# Orchestrate teams of Claude Code sessions
Source: https://code.claude.com/docs/en/agent-teams

Coordinate multiple Claude Code instances working together as a team, with inter-agent messaging and centralized management.

> [!WARNING]
>
> Agent teams are experimental and disabled by default. Enable them by setting `CLAUDE_CODE_EXPERIMENTAL_AGENT_TEAMS=1` in your [settings.json](/docs/en/settings) or environment. Agent teams have [known limitations](#limitations) around session resumption, task coordination, and shutdown behavior.

Agent teams let you coordinate multiple Claude Code instances working together. One session acts as the team lead, coordinating work, assigning tasks, and synthesizing results. Teammates work independently, each in its own context window, and communicate directly with each other. You can also talk to any teammate directly without going through the lead.

Before you set up a team, check whether a lighter option does the job. [Subagents](/docs/en/sub-agents) work within a single session, and with [cross-session messaging](/docs/en/cross-session-messaging) Claude can pass findings between the sessions you run yourself.

## When to use agent teams

Agent teams are most effective for tasks where parallel exploration adds real value. See [use case examples](#use-case-examples) for full scenarios. The strongest use cases are:

* **Research and review**: multiple teammates can investigate different aspects of a problem simultaneously, then share and challenge each other's findings
* **New modules or features**: teammates can each own a separate piece without stepping on each other
* **Debugging with competing hypotheses**: teammates test different theories in parallel and converge on the answer faster
* **Cross-layer coordination**: changes that span frontend, backend, and tests, each owned by a different teammate

Agent teams add coordination overhead and use significantly more tokens than a single session. They work best when teammates can operate independently. For sequential tasks, same-file edits, or work with many dependencies, a single session or [subagents](/docs/en/sub-agents) are more effective.

### Compare with subagents

Both agent teams and [subagents](/docs/en/sub-agents) let you parallelize work, but they operate differently. For separate sessions that pass messages to each other without a team, see [cross-session messaging](/docs/en/cross-session-messaging).

![Diagram comparing subagent and agent team architectures. Subagents are spawned by the main agent, do work, and report results back. Agent teams coordinate through a shared task list, with teammates communicating directly with each other.](https://mintcdn.com/claude-code/nsvRFSDNfpSU5nT7/images/subagents-vs-agent-teams-light.png?fit=max\&auto=format\&n=nsvRFSDNfpSU5nT7\&q=85\&s=2f8db9b4f3705dd3ab931fbe2d96e42a)

Subagents report results back to the main agent. In agent teams, teammates communicate directly with each other.

| | Subagents | Agent teams |
| :- | :- | :- |
| **Context** | Own context window; results return to the caller | Own context window; fully independent |
| **Communication** | Return a result to the caller. Subagents that Claude [named](/docs/en/sub-agents#subagent-names) when it spawned them can also [message each other](/docs/en/sub-agents#what-loads-at-startup) | Teammates message each other directly |
| **Coordination** | Main agent manages all work | Self-coordination through messages, plus a shared task list for [agents that have the Task tools](/docs/en/tools-reference#task-tool-availability) |
| **Best for** | Focused tasks where only the result matters | Complex work requiring discussion and collaboration |
| **Token cost** | Lower: results summarized back to main context | Higher: each teammate is a separate Claude instance |

Use subagents when you need quick, focused workers that report back. Use agent teams when teammates need to share findings, challenge each other, and coordinate on their own.

## Enable agent teams

Agent teams are disabled by default. Enable them by setting the `CLAUDE_CODE_EXPERIMENTAL_AGENT_TEAMS` environment variable to `1`, either in your shell environment or through [settings.json](/docs/en/settings):

```json settings.json theme={null}
{
  "env": {
    "CLAUDE_CODE_EXPERIMENTAL_AGENT_TEAMS": "1"
  }
}
```

Enabling agent teams also changes ordinary delegation. Claude may [name a subagent](/docs/en/sub-agents#subagent-names) on its own, and while agent teams are enabled, a subagent that Claude names launches as a teammate, so teams can form even when you didn't ask for one. For more, see [How Claude starts agent teams](#how-claude-starts-agent-teams); to turn the behavior off, see [Claude spawns teammates instead of subagents](#claude-spawns-teammates-instead-of-subagents).

Spawning teammates also requires an interactive session. In [non-interactive mode](/docs/en/headless) with the `-p` flag, including Agent SDK sessions, Claude doesn't spawn teammates, and a subagent that Claude names runs as an ordinary [subagent](/docs/en/sub-agents) even with agent teams enabled.

## Start your first agent team

After enabling agent teams, describe the task and the teammates you want in natural language. Claude spawns them and coordinates work based on your prompt.

This example works well because the three roles are independent and can explore the problem without waiting on each other:

```text wrap theme={null}
I'm designing a CLI tool that helps developers track TODO comments across
their codebase. Spawn three teammates to explore this from different angles:
one on UX, one on technical architecture, one playing devil's advocate.
```

From there, Claude populates a [shared task list](/docs/en/interactive-mode#task-list) in a [session that has the Task tools](/docs/en/tools-reference#task-tool-availability), spawns teammates for each perspective, has them explore the problem, and synthesizes findings when finished.

Claude may sometimes use [subagents](/docs/en/sub-agents) instead of creating a team. Subagents appear in the same agent panel as teammates, so the panel alone doesn't confirm a team formed. If Claude spawned subagents instead, ask again and explicitly request an agent team.

The lead's terminal lists teammates in the agent panel below the prompt input. From the panel:

* **Up and down arrows**: select a teammate
* **Enter**: open the selected teammate's transcript and message it directly
* **Escape**: clear the selection. While you're viewing a teammate's transcript, Escape interrupts that teammate's current turn

An idle teammate's row stays in the panel while any teammate or subagent is still working, so you can select it to review its transcript or send it more work. Once every agent in the panel is idle, idle rows hide after 30 seconds and reappear on the teammate's next turn; the teammate stays running and addressable while hidden.

When more than three teammates are idle at once, the rows beyond the first three collapse into a single row. That row counts the collapsed teammates, such as `2 idle agents` when five are idle. Select it and press Enter to expand the collapsed rows, or press Esc to collapse them again. Working teammates and the teammate you're viewing keep their own rows.

If you want each teammate in its own split pane, see [Choose a display mode](#choose-a-display-mode).

## Control your agent team

Tell the lead what you want in natural language. It handles team coordination, task assignment, and delegation based on your instructions.

### Choose a display mode

Agent teams support two display modes:

* **In-process**: all teammates run inside your main terminal. Use the up and down arrow keys in the agent panel to select a teammate, then press Enter to view it and type to message it directly. Works in any terminal.
* **Split panes**: each teammate gets its own pane. You can see everyone's output at once and switch to a pane to interact directly. Requires tmux or iTerm2. On Windows, run Claude Code and tmux inside [WSL](/docs/en/setup#install-in-wsl).

> [!NOTE]
>
> `tmux` has known limitations on certain operating systems and traditionally works best on macOS. Using `tmux -CC` in iTerm2 is the suggested entrypoint into `tmux`.
>
> If you use split panes and set usage tags with [`/tags`](/docs/en/commands), use tmux, including `tmux -CC` in iTerm2. Usage from teammates in iTerm2 panes without tmux isn't tagged.

With agent teams [enabled](#enable-agent-teams), follow these steps to give each teammate its own pane:

**1. Install tmux or set up iTerm2**

Split-pane mode requires either [tmux](https://github.com/tmux/tmux/wiki) or iTerm2 with the [`it2` CLI](https://github.com/mkusaka/it2). Set up the one you'll run Claude Code in:

* **tmux**: install through your system's package manager. See the [tmux wiki](https://github.com/tmux/tmux/wiki/Installing) for platform-specific instructions.
* **iTerm2**: install the [`it2` CLI](https://github.com/mkusaka/it2), then enable the Python API in **iTerm2 > Settings > General > Magic > Enable Python API**.

**2. Turn on split panes**

Teammates run in-process until you change the [`teammateMode`](/docs/en/settings-reference#teammatemode) setting.

Set it to `"auto"` in `~/.claude/settings.json`:

```json theme={null}
{
  "teammateMode": "auto"
}
```

With `"auto"`, teammates open in split panes when you run Claude Code inside tmux or iTerm2, and run in-process in other terminals.

**3. Start Claude Code and spawn teammates**

Run `claude` inside tmux or in iTerm2, then ask Claude to spawn teammates.

If a setup prompt for `it2` appears in iTerm2, select **Install it2 now** to open the panes in your iTerm2 window.

If you run Claude Code on macOS, Linux, or WSL outside tmux and iTerm2, or the panes don't open in your iTerm2 window, change the `teammateMode` setting again, then restart:

* **Outside tmux and iTerm2**: with tmux installed, set `teammateMode` to `"tmux"`. The panes open in a separate tmux session. To watch them, copy the command from the `View teammates` line at the Claude Code prompt and run that command in a second terminal.
* **Panes don't open in your iTerm2 window**: set `teammateMode` to `"iterm2"` to use iTerm2's own panes. Teammates then start only when you run Claude Code in iTerm2 with `it2` set up.

To set the mode for a single session, pass it as a flag:

```bash theme={null}
claude --teammate-mode auto
```

The `--teammate-mode` flag is experimental and doesn't appear in `claude --help`.

### Specify teammates and models

Claude decides the number of teammates to spawn based on your task, or you can specify exactly what you want:

```text wrap theme={null}
Spawn 4 teammates to refactor these modules in parallel. Use Sonnet for
each teammate.
```

Claude Code picks each teammate's model from the first of these that applies:

1. The model your spawn prompt names for that teammate.
2. For a teammate spawned from a [subagent definition](#use-subagent-definitions-for-teammates), the definition's `model`, where `inherit` selects the lead's model.
3. [`CLAUDE_CODE_SUBAGENT_MODEL`](/docs/en/model-config#environment-variables), when it's set to anything other than `inherit`.
4. The lead's current model.

If an installed [mod](/docs/en/plugins/mods/overview) sets a model in its [`agent.spawn`](/docs/en/plugins/mods/reference#subagents) hook, Claude Code uses that model in place of the first source.

If you set [`CLAUDE_CODE_SUBAGENT_MODEL_FORCE=1`](/docs/en/sub-agents#run-every-subagent-on-one-model), the first two sources don't apply. Claude Code picks every teammate's model from `CLAUDE_CODE_SUBAGENT_MODEL` when it's set to anything other than `inherit`, and from the lead's current model otherwise. Requires Claude Code v2.1.257 or later.

> [!NOTE]
>
> `teammateDefaultModel` was removed in v2.1.234; Claude Code ignores a leftover value. Name the model in your prompt instead.

Claude Code checks the model it selects for a teammate against any [`availableModels`](/docs/en/model-config#restrict-model-selection) allowlist. When the allowlist blocks a value, Claude Code substitutes another model:

* **Family alias such as `opus`**: On the Anthropic API and Claude Platform on AWS, Claude Code runs the teammate on the newest version of that family the allowlist permits. On providers with provider-specific model IDs, where the [substitution doesn't operate](/docs/en/model-config#restrict-model-selection), a blocked alias falls back like any other blocked value per the next bullet
* **Any other blocked value, including a family alias on providers where the substitution doesn't operate, or one whose family has no permitted version**: Claude Code runs the teammate on the lead's model instead. If you set `CLAUDE_CODE_SUBAGENT_MODEL`, Claude Code tries that model first, under these same rules

By default, a teammate on the lead's model inherits the lead's [effort level](/docs/en/model-config#adjust-effort-level). In split-pane mode this applies from v2.1.186; earlier versions did not pass the lead's session effort to split-pane teammates. For a teammate on another model, see [Effort level of subagents and teammates](/docs/en/model-config#effort-level-of-subagents-and-teammates).

### Have teammates plan before implementing

For complex or risky tasks, you can have teammates plan before implementing. A teammate that Claude spawns while the lead is in [plan mode](/docs/en/permission-modes#analyze-before-you-edit-with-plan-mode) also works in plan mode until its plan is ready.

Start the lead with the `--permission-mode plan` flag, then ask for the teammate:

```text wrap theme={null}
Spawn an architect teammate to refactor the authentication module.
```

When that teammate finishes planning, it sends a plan approval request to the lead. If you haven't changed that teammate's permission mode since it was spawned, Claude Code approves the plan as soon as the request arrives, without the lead reviewing it. Once approved, the teammate exits plan mode and begins implementation. Claude Code passes it the lead's current [permission mode](#permissions), or Manual if that's plan mode.

If you put a running in-process teammate in plan mode by pressing [`Shift+Tab`](/docs/en/permission-modes#switch-permission-modes) while viewing its session, the lead reviews that run's plan instead of Claude Code approving it. The lead approves it or sends it back for revision, and by default you aren't asked.

### Talk to teammates directly

Each teammate is a full, independent Claude Code session. You can message any teammate directly to give additional instructions, ask follow-up questions, or redirect their approach.

* **In-process mode**: use the up and down arrow keys in the agent panel to select a teammate, then press Enter to view its session and type to send it a message. Press `x` on a selected teammate to stop it. Press Ctrl+T to toggle the task list.
* **Split-pane mode**: switch to a teammate's pane to interact with their session directly.

While you're viewing an in-process teammate, plain text and [skills](/docs/en/skills) go to that teammate, and built-in commands go to the lead's session, with these safeguards:

* `/compact`, `/clear`, and `/rewind` act on the lead's conversation, so Claude Code asks you to confirm before running one of them from this view.
* `/model` and `/fast` set the lead's model and [fast mode](/docs/en/fast-mode#toggle-fast-mode-while-claude-is-working), so they don't run from this view.

### Assign and claim tasks

A shared task list coordinates work among [agents that have the Task tools](/docs/en/tools-reference#task-tool-availability). The lead creates tasks and teammates work through them. Tasks have three states: pending, in progress, and completed. A task can also depend on other tasks and shows as blocked in the task list until they're completed. You or the lead can assign a blocked task.

Agents [without the Task tools](/docs/en/tools-reference#task-tool-availability) coordinate through messages instead of the shared task list.

The lead can assign tasks explicitly, or teammates can self-claim:

* **Lead assigns**: tell the lead which task to give to which teammate
* **Self-claim**: after finishing a task, a teammate picks up the next unassigned, unblocked task on its own

### Shut down teammates

To gracefully end a teammate's session, refer to it by name. For example, with a teammate named researcher:

```text wrap theme={null}
Ask the researcher teammate to shut down
```

The lead sends a shutdown request. The teammate can approve, exiting gracefully, or reject with an explanation.

Claude Code removes the team config directory when the lead's session exits normally. See [Architecture](#architecture) for which directories are removed and which stay on disk.

### Enforce quality gates with hooks

Use [hooks](/docs/en/hooks) to enforce rules when teammates finish work or tasks are created or completed:

* [`TeammateIdle`](/docs/en/hooks#teammateidle): runs when a teammate is about to go idle. Exit with code 2 to send feedback and keep the teammate working.
* [`TaskCreated`](/docs/en/hooks#taskcreated): runs when a task is being created. Exit with code 2 to prevent creation and send feedback.
* [`TaskCompleted`](/docs/en/hooks#taskcompleted): runs when a task is being marked complete. Exit with code 2 to prevent completion and send feedback.

## How agent teams work

This section covers the architecture and mechanics behind agent teams. If you want to start using them, see [Control your agent team](#control-your-agent-team) above.

### How Claude starts agent teams

To start a team, ask Claude for teammates. Claude launches a teammate when it calls the [Agent tool](/docs/en/tools-reference) with a [`name`](/docs/en/sub-agents#subagent-names) while agent teams are enabled, unless the call is a [fork](/docs/en/sub-agents#fork-the-current-conversation) or passes `isolation` on the call itself. Claude Code doesn't ask you to confirm the launch.

Claude also names ordinary subagents on its own so it can message them later. Those calls follow the same rule, so teams can form even when you didn't ask for one. If you want subagents instead, [turn agent teams off](#claude-spawns-teammates-instead-of-subagents).

### Architecture

An agent team consists of:

| Component | Role |
| :- | :- |
| **Team lead** | The main Claude Code session that spawns teammates and coordinates work |
| **Teammates** | Separate Claude Code instances that each work on assigned tasks |
| **Task list** | Shared list of work items for [agents that have the Task tools](/docs/en/tools-reference#task-tool-availability) |
| **Mailbox** | Messaging system for communication between agents |

Each agent's mailbox is a JSON file at `~/.claude/teams/{team-name}/inboxes/{agent-name}.json`. Claude Code validates every entry when it reads a mailbox file. Entries that don't match the message format are reported as errors and removed from the file; the valid messages are still delivered.

Claude Code reports a message as sent only when the write to the recipient's mailbox file succeeds, whether the message is plain text or a structured protocol message such as a plan approval or shutdown request. When the write fails, for example because the disk is full or the mailbox directory isn't writable, the sending agent receives an error and nothing is sent. See [Failed to write to a teammate's inbox](/docs/en/errors#failed-to-write-to-a-teammate-inbox) for the error messages and recovery steps.

Claude Code manages task dependencies automatically: when a teammate completes a task that other tasks depend on, it unblocks the dependent tasks without any action from you.

Teams and tasks are stored locally under a session-derived name. The name is `session-` followed by the first eight characters of the session ID:

* **Team config**: `~/.claude/teams/{team-name}/config.json`. Claude Code removes the team config directory when the lead's session exits normally.
* **Task list**: `~/.claude/tasks/{team-name}/`. This directory stays on disk after the session ends. To change [how long Claude Code keeps it](/docs/en/claude-directory#cleaned-up-automatically), set [`cleanupPeriodDays`](/docs/en/settings-reference#cleanupperioddays).

Claude Code generates both of these automatically at session startup and updates them as teammates join, go idle, or leave.

The team config stores runtime state such as session IDs and tmux pane IDs, so don't create or edit it yourself.

To define reusable teammate roles, use [subagent definitions](#use-subagent-definitions-for-teammates) instead.

The team config contains a `members` array with each member's name and agent ID. The lead's entry always carries the agent type `team-lead`. A teammate's entry carries whatever agent type the lead named when spawning it, whether a [built-in type](/docs/en/sub-agents#built-in-subagents) or a [subagent definition](#use-subagent-definitions-for-teammates), and omits the field when the lead named none. Teammates can read this file to discover other team members.

There is no project-level equivalent of the team config. A file like `.claude/teams/teams.json` in your project directory is not recognized as configuration; Claude treats it as an ordinary file.

### Use subagent definitions for teammates

When spawning a teammate in either display mode, you can reference a [subagent](/docs/en/sub-agents) type from the project, user, managed, or plugin [subagent scope](/docs/en/sub-agents#choose-the-subagent-scope). This lets you define a role once, such as a security-reviewer or test-runner, and reuse it both as a delegated subagent and as an agent team teammate.

To use a subagent definition, name it when you ask Claude to spawn the teammate:

```text wrap theme={null}
Spawn a teammate using the security-reviewer agent type to audit the auth module.
```

Claude Code reads the subagent definition you named and applies these parts of it to the teammate. Where a part depends on the teammate's [display mode](#choose-a-display-mode), the entry says so:

* **`tools`**: Claude Code limits the teammate to the tools in the definition's `tools` list, plus Read, Write, and Edit when the definition has [persistent memory](/docs/en/sub-agents#enable-persistent-memory) enabled. For an in-process teammate, Claude Code adds `SendMessage` to that list, and in a [session that has the Task tools](/docs/en/tools-reference#task-tool-availability) it adds `TaskCreate`, `TaskGet`, `TaskList`, and `TaskUpdate` too.
* **`model`**: Claude Code uses the definition's `model` in either display mode when your spawn prompt doesn't name one. See [how Claude Code picks a teammate's model](#specify-teammates-and-models).
* **`disallowedTools`**: for an in-process teammate, Claude Code removes the tools in the definition's `disallowedTools` from the teammate's set. `SendMessage` and the Task tools it adds stay available even when the list names them.
* **`effort`**: for an in-process teammate, Claude Code applies the definition's [`effort`](/docs/en/sub-agents#supported-frontmatter-fields) under the [frontmatter effort rules](/docs/en/model-config#set-the-effort-level).
* **`autoCompactWindow`**: for an in-process teammate, Claude Code applies the definition's [`autoCompactWindow`](/docs/en/sub-agents#supported-frontmatter-fields) under [that field's rules](/docs/en/sub-agents#subagent-auto-compact-window). A split-pane teammate ignores the field. Requires Claude Code v2.1.296 or later.
* **Body**: for an in-process teammate, Claude Code appends the definition's body to its default system prompt as additional instructions. For a split-pane teammate, Claude Code uses the body in place of its default system prompt.
* **`skills`**: Claude Code doesn't apply the definition's `skills` to a teammate in either display mode. The teammate loads skills from your project and user settings.
* **`mcpServers`**: for a split-pane teammate, Claude Code applies the definition's `mcpServers` under the [rules for that field](/docs/en/sub-agents#scope-mcp-servers-to-a-subagent), which cover a session started with `--agent` as well. An in-process teammate ignores the field and loads MCP servers from your project and user settings.

When Claude messages an in-process teammate that is no longer running, Claude Code brings it back in the same session. The teammate gets any conversation saved for it, with the message as its next prompt. For a session you exit and resume, see [Limitations](#limitations).

For a teammate it brings back, Claude Code re-applies a definition that came from a project's `.claude/agents/` directory or an `--add-dir` directory only if you've [trusted the folder the agent file is in](/docs/en/permissions#what-runs-before-you-trust-a-folder). Trusting a parent folder doesn't count. Until then, the teammate comes back with none of the definition's tools or instructions, keeping only the tools Claude Code adds to every in-process teammate. See [the teammate's agent definition was not restored](/docs/en/errors#teammate-agent-definition-not-restored) for the notice text.

### Permissions

To cycle a running teammate's permission mode, press [`Shift+Tab`](/docs/en/permission-modes#switch-permission-modes), though an in-process teammate can run in the lead's mode instead. For a split-pane teammate, press it in its pane. For an [in-process](#choose-a-display-mode) teammate, press it while [viewing its session](#talk-to-teammates-directly), and the teammate checks its mode when it starts its next turn.

> [!NOTE]
>
> An in-process teammate that isn't in [plan mode](#have-teammates-plan-before-implementing) runs in the lead's mode while the lead is in [`acceptEdits`](/docs/en/permission-modes#auto-approve-file-edits-with-acceptedits-mode), [`auto`](/docs/en/permission-modes#eliminate-prompts-with-auto-mode), or [`bypassPermissions`](/docs/en/permission-modes#skip-all-checks-with-bypasspermissions-mode) mode. Switching the teammate to Manual doesn't change that, even if its status bar shows Manual.
>
> To have it ask before it edits, press Enter on the `main` row in the agent panel and switch the lead to Manual mode too. The lead then asks too, as does any other teammate in Manual mode.

You can't set per-teammate permission modes at spawn time. A new teammate starts with the lead's mode, including `bypassPermissions` mode, which `--dangerously-skip-permissions` turns on. If the lead is in [`dontAsk` mode](/docs/en/permission-modes#allow-only-pre-approved-tools-with-dontask-mode), the teammate starts in [Manual mode](/docs/en/permission-modes#available-modes) instead. For a split-pane teammate of a lead in Manual or `dontAsk` mode, this requires Claude Code v2.1.317 or later.

An [in-process](#choose-a-display-mode) teammate runs under the lead's live allow and deny rules, so [`--disallowedTools`](/docs/en/cli-reference#cli-flags), `--tools`, and `--allowedTools` all apply to it. For a split-pane teammate, check each flag:

* **`--disallowedTools` and `--tools`**: the teammate starts with the lead's command-line deny rules and tool list. Requires Claude Code v2.1.309 or later.
* **`--allowedTools`**: Claude Code doesn't pass this flag to a split-pane teammate, so an action you allowed with it alone isn't pre-approved there. To approve those actions ahead of time, put the rules under `permissions.allow` in [`--settings`](/docs/en/settings#change-a-setting-for-one-session) when you start the lead. For example, run `claude --settings '{"permissions":{"allow":["Bash(npm *)"]}}'` in your shell. The rules apply to the lead and each split-pane teammate for that session.

Answer each teammate permission prompt where it appears: in the lead session, or in a split-pane teammate's own pane. For how a teammate's plan gets approved, see [Have teammates plan before implementing](#have-teammates-plan-before-implementing).

#### Messages between agents

A message that a teammate or [one of your other Claude Code sessions](/docs/en/cross-session-messaging#how-a-session-treats-an-incoming-message) sends with `SendMessage` can't answer a permission prompt on your behalf.

In [auto mode](/docs/en/permission-modes#eliminate-prompts-with-auto-mode), the classifier applies two checks to messages between agents:

* It treats an approval claim relayed from another agent as untrusted input rather than confirmation from you.
* It reviews `SendMessage` messages before Claude Code delivers them, including structured protocol messages such as a shutdown request. A message it blocks isn't delivered. Before you rely on this review, check [which messages skip it](/docs/en/permission-modes#how-the-classifier-evaluates-actions).

### Context and communication

Each teammate has its own context window. When spawned, a teammate loads the same project context as a regular session: CLAUDE.md, MCP servers, and skills. If you start the lead with [`--setting-sources`](/docs/en/cli-reference#cli-flags), teammates load from the same restricted list of sources. Before v2.1.281, [split-pane](#choose-a-display-mode) teammates loaded every settings source.

A teammate also receives the spawn prompt from the lead. The lead's conversation history does not carry over.

**How teammates share information:**

* **Automatic message delivery**: when teammates send messages, they're delivered automatically to recipients.
* **Idle notifications**: when a teammate finishes and stops, it automatically notifies the lead and includes its final answer in the notification. A teammate whose turn ends on an API error notifies the lead that it failed and includes the error text.
* **Shared task list**: [agents that have the Task tools](/docs/en/tools-reference#task-tool-availability) can see task status and claim available work.
* **Teammate messaging**: send a message to one specific teammate by name. To reach everyone, send one message per recipient.

The lead assigns every teammate a name when it spawns them, and any teammate can message any other by that name. To get predictable names you can reference in later prompts, tell the lead what to call each teammate in your spawn instruction.

### Token usage

Agent teams use significantly more tokens than a single session. Each teammate has its own context window, and token usage scales with the number of active teammates. For research, review, and new feature work, the extra tokens are usually worthwhile. For routine tasks, a single session is more cost-effective. See [agent team token costs](/docs/en/costs#agent-team-token-costs) for usage guidance.

An in-process teammate's requests fall outside the main conversation's [cache TTL bucket](/docs/en/prompt-caching#which-ttl-each-request-gets), so its cache holds for five minutes by default, including on a Claude subscription. To keep it for an hour, set [`subagentPromptCacheTtl`](/docs/en/settings-reference#subagentpromptcachettl) to `1h`. The API bills 1-hour cache writes at a higher rate.

## Use case examples

These examples show how agent teams handle tasks where parallel exploration adds value.

### Run a parallel code review

A single reviewer tends to gravitate toward one type of issue at a time. Splitting review criteria into independent domains means security, performance, and test coverage all get thorough attention simultaneously. The prompt assigns each teammate a distinct lens so they don't overlap:

```text wrap theme={null}
Spawn three teammates to review PR #142:
- One focused on security implications
- One checking performance impact
- One validating test coverage
Have them each review and report findings.
```

Each reviewer works from the same PR but applies a different filter. The lead synthesizes findings across all three after they finish.

### Investigate with competing hypotheses

When the root cause is unclear, a single agent tends to find one plausible explanation and stop looking. The prompt fights this by making teammates explicitly adversarial: each one's job is not only to investigate its own theory but to challenge the others'.

```text wrap theme={null}
Users report the app exits after one message instead of staying connected.
Spawn 5 agent teammates to investigate different hypotheses. Have them talk to
each other to try to disprove each other's theories, like a scientific
debate. Update the findings doc with whatever consensus emerges.
```

The debate structure is the key mechanism here. Sequential investigation suffers from anchoring: once one theory is explored, subsequent investigation is biased toward it.

With multiple independent investigators actively trying to disprove each other, the theory that survives is much more likely to be the actual root cause.

## Best practices

### Give teammates enough context

Teammates load project context automatically, including CLAUDE.md, MCP servers, and skills, but they don't inherit the lead's conversation history. See [Context and communication](#context-and-communication) for details. Include task-specific details in the spawn prompt:

```text wrap theme={null}
Spawn a security reviewer teammate with the prompt: "Review the authentication module
at src/auth/ for security vulnerabilities. Focus on token handling, session
management, and input validation. The app uses JWT tokens stored in
httpOnly cookies. Report any issues with severity ratings."
```

### Choose an appropriate team size

There's no hard limit on the number of teammates, but practical constraints apply:

* **Token costs scale linearly**: each teammate has its own context window and consumes tokens independently. See [agent team token costs](/docs/en/costs#agent-team-token-costs) for details.
* **Coordination overhead increases**: more teammates means more communication, task coordination, and potential for conflicts
* **Diminishing returns**: beyond a certain point, additional teammates don't speed up work proportionally

Start with 3-5 teammates for most workflows. This balances parallel work with manageable coordination. If you have 15 independent tasks, 3 teammates is a good starting point.

Scale up only when the work benefits from having teammates work simultaneously. Three focused teammates often outperform five scattered ones.

### Size tasks appropriately

* **Too small**: coordination overhead exceeds the benefit
* **Too large**: teammates work too long without check-ins, increasing risk of wasted effort
* **Just right**: self-contained units that produce a clear deliverable, such as a function, a test file, or a review

> [!TIP]
>
> The lead breaks work into tasks and assigns them to teammates automatically. If it isn't creating enough tasks, ask it to split the work into smaller pieces. Having 5-6 tasks per teammate keeps everyone productive and lets the lead reassign work if someone gets stuck.

### Wait for teammates to finish

Sometimes the lead starts implementing tasks itself instead of waiting for teammates. If you notice this:

```text wrap theme={null}
Wait for your teammates to complete their tasks before proceeding
```

### Start with research and review

If you're new to agent teams, start with tasks that have clear boundaries and don't require writing code: reviewing a PR, researching a library, or investigating a bug. These tasks show the value of parallel exploration without the coordination challenges that come with parallel implementation.

### Avoid file conflicts

Two teammates editing the same file leads to overwrites. Break the work so each teammate owns a different set of files.

### Monitor and steer

Check in on teammates' progress, redirect approaches that aren't working, and synthesize findings as they come in. Letting a team run unattended for too long increases the risk of wasted effort.

## Troubleshooting

### Teammates not appearing

If teammates aren't appearing after you ask Claude to spawn them:

* In in-process mode, teammates appear in the agent panel below the prompt input. Use the up and down arrow keys to select one, then press Enter to view it.
* A teammate row that disappeared after sitting idle has been hidden, not stopped. Idle rows hide 30 seconds after the whole panel goes idle and reappear on the teammate's next turn. When more than three teammates are idle, their surplus rows collapse into a single `N idle agents` row that Enter expands. Send the teammate a message by name to bring a hidden row back.
* Check that the task you gave Claude was complex enough to warrant a team. Claude decides whether to spawn teammates based on the task.
* If you explicitly requested split panes, ensure tmux is installed and available in your PATH on macOS, Linux, or WSL:
  ```bash theme={null}
  which tmux
  ```
* For iTerm2, verify the `it2` CLI is installed and the Python API is enabled in iTerm2 preferences.

### Claude spawns teammates instead of subagents

While agent teams are enabled, a subagent that Claude names in the lead's session launches as a teammate. Claude [can name subagents on its own](#how-claude-starts-agent-teams), so this can happen during delegation you never framed as team work.

To make named subagents launch as subagents again, turn agent teams off by setting `CLAUDE_CODE_EXPERIMENTAL_AGENT_TEAMS` to `0`:

```json settings.json theme={null}
{
  "env": {
    "CLAUDE_CODE_EXPERIMENTAL_AGENT_TEAMS": "0"
  }
}
```

You don't need to start a new session: Claude Code reapplies settings-file `env` values to the running session when you save, and rereads the variable each time Claude spawns a subagent, so the next subagent Claude names launches as a subagent.

Setting the variable to `0` in your user `settings.json` overrides a shell export. Other settings sources can still enable agent teams:

* **Higher-precedence settings files**: project settings, local settings, and a `--settings` payload apply after user settings, so an `env` entry that sets the variable to `1` in any of them wins. See [Settings precedence](/docs/en/settings#settings-precedence).
* **Managed settings**: [managed settings](/docs/en/server-managed-settings) apply after every other source. If your organization enables agent teams there, ask your administrator to change the managed value.

After the change, Claude may still name subagents, and the name keeps working as a [`SendMessage` address](/docs/en/sub-agents#resume-subagents). Claude receives each subagent's result when it completes.

### Too many permission prompts

To get fewer teammate permission prompts, pre-approve common operations in your [permission settings](/docs/en/permissions) before spawning teammates.

### Agents stopping early

Teammates may stop after encountering errors. Check their output by selecting the teammate in the agent panel and pressing Enter in in-process mode, or by switching to its pane in [split-pane mode](#choose-a-display-mode), then either:

* Give them additional instructions directly
* Spawn a replacement teammate to continue the work

A message from the lead or another teammate wakes an in-process teammate that is waiting to retry a failed API request, so it retries immediately instead of waiting for the full retry delay.

The lead can stop early too, deciding the team is finished before all tasks are actually complete. If that happens, tell it to keep going.

### Orphaned tmux sessions

How you stop teammates still running in tmux after the lead's session ends depends on where you started the lead:

* **Inside tmux**: close the teammate panes in your own tmux window
* **Outside tmux**: the panes are in a session named `claude-swarm` on a separate tmux server, which you reach with tmux's `-L` flag

To end a leftover `claude-swarm` session, follow these steps in your shell:

**1. Find the server's socket**

List tmux's sockets, and look for any named `claude-swarm-` followed by the lead's process ID:

```bash theme={null}
ls "${TMUX_TMPDIR:-/tmp}/tmux-$(id -u)/"
```

**2. Check that the lead has exited**

Replace `<lead-pid>` with the process ID from the socket name:

```bash theme={null}
ps -p <lead-pid>
```

Continue if the output shows only a header line. If it lists a process, skip this socket so you don't end a team that's still running.

**3. End the session**

Use the same `<lead-pid>` value to end the `claude-swarm` session:

```bash theme={null}
tmux -L claude-swarm-<lead-pid> kill-session -t claude-swarm
```

If you see `no server running`, the session has already ended.

## Limitations

Agent teams are experimental. Current limitations to be aware of:

* **Exiting and resuming leaves in-process teammates stopped**: if the lead can't reach a teammate afterward, tell it to spawn a new one.
* **Task status can lag**: teammates sometimes fail to mark tasks as completed, which blocks dependent tasks. If a task appears stuck, check whether the work is actually done and update the task status manually or tell the lead to nudge the teammate.
* **Shutdown can be slow**: teammates finish their current request or tool call before shutting down, which can take time.
* **One team per session**: a session has exactly one team, scoped to that session. You can't create additional named teams or share a team across sessions.
* **No nested teams**: teammates cannot spawn their own teammates. Only the lead can manage the team.
* **No background subagents from in-process teammates**: an in-process teammate's own subagents run in the foreground, because a teammate's background work can't outlive the lead's process. Claude Code returns an error when a teammate spawns a subagent whose definition sets `background: true`. A teammate's `run_in_background: true` request also fails, either with an error or by running silently in the foreground. Subagents launched from the main conversation follow the [background default](/docs/en/sub-agents#run-subagents-in-foreground-or-background).
* **Lead is fixed**: the main session is the lead for its lifetime. You can't promote a teammate to lead or transfer leadership.
* **No per-teammate permission modes at spawn**: teammates start with the permission mode described under [Permissions](#permissions).
* **Split panes require tmux or iTerm2**: the default in-process mode works in any terminal.

## Next steps

Explore related approaches for parallel work and delegation:

* **Lightweight delegation**: [subagents](/docs/en/sub-agents) spawn helper agents for research or verification within your session, better for tasks that don't need inter-agent coordination
* **Messaging between your own sessions**: [cross-session messaging](/docs/en/cross-session-messaging) lets Claude pass findings between the sessions you run yourself
* **Manual parallel sessions**: [Git worktrees](/docs/en/worktrees) let you run multiple Claude Code sessions yourself without automated team coordination