# Manage multiple agents with agent view
Source: https://code.claude.com/docs/en/agent-view

Dispatch and manage many Claude Code sessions from one screen. Agent view shows what every session is doing and which ones need your input.

Agent view, opened with `claude agents`, is one screen for all your background sessions: what's running, what needs your input, and what's done. Dispatch new sessions, watch their state at a glance instead of scrolling through transcripts, and step in only when one needs you. Each background session is a full Claude Code conversation that keeps running without a terminal attached, so you can open it, reply, and leave whenever you want.

![Agent view in a terminal. A line at the top counts the sessions awaiting input, working, and completed. Four sessions are grouped under Needs input, Working, and Completed. Each row shows the session's name, its latest status or question, and a time. At the bottom are an input for describing a new task and a row of keyboard hints.](https://mintcdn.com/claude-code/DEDiQLmRznKLGtmF/images/agent-view-light.png?fit=max\&auto=format\&n=DEDiQLmRznKLGtmF\&q=85\&s=ea474b1cca274314b24378a8565eeb43)

Use agent view when you have several independent tasks Claude can work on without you watching every step. Dispatch a bug fix, a pull request review, and a flaky-test investigation as three rows, keep working in another window, and check back when a row shows it needs you or has a result.

When you want to work more directly in any agent's session, attach to the row to enter the full conversation.

To compare agent view with subagents, agent teams, and worktrees, see [Run agents in parallel](/docs/en/agents). Agent view runs sessions on your machine and you dispatch each one; to have Claude start and track parallel sessions in the cloud from one conversation instead, see [Projects](/docs/en/claude-projects).

> [!NOTE]
>
> Agent view is in research preview. The interface and keyboard shortcuts may change as the feature evolves.

## Quick start

This walkthrough covers the core agent view loop: dispatch a task, watch its row update as Claude works, peek to check on it and reply, and attach for the full conversation. The session you dispatch keeps running after you close agent view, so you can leave and come back to it.

**1. Open agent view**

From your shell, run:

```bash theme={null}
claude agents
```

If you haven't yet accepted the [workspace trust dialog](/docs/en/permissions#project-allow-rules-and-workspace-trust) for the directory, Claude Code shows it before agent view opens, the same dialog `claude` shows. Accept to save trust for the workspace and continue. If you decline, Claude Code exits without opening agent view.

Agent view opens with an input at the bottom and a table that fills in as sessions start. Press `Esc` to return to your shell; if you opened agent view by backgrounding a session with `←`, `Esc` returns to that conversation instead. Your sessions keep running while you're away and reappear the next time you open agent view.

**2. Dispatch a session**

Type a prompt describing a task and press `Enter`. A new background session starts on that task and appears as a row showing whether it's working, waiting on you, or done. The new session uses the model shown in the agent view header. [Which permission mode it starts in](#permission-mode-model-and-effort) depends on how you opened agent view.

Every prompt you enter here starts its own new session. Typing another prompt and pressing `Enter` launches a second session alongside the first rather than sending a follow-up to it. You can run several in parallel this way.

Each session uses your subscription quota independently, so see [Limitations](#limitations) before dispatching many at once.

**3. Peek and reply**

Select a row with the arrow keys and press `Space` to open the peek panel. It shows the session's most recent output, or the question it's waiting on, rather than the full transcript. Type a reply and press `Enter` to send it without leaving agent view.

**4. Attach and detach**

Press `Enter` or `→` on a row to attach when you want the full conversation. The session takes over the terminal as a full interactive Claude Code session. Press `←` on an empty prompt to detach and return to the table.

**5. Bring an existing session in**

This step needs a running session. If you followed the earlier steps you don't have one open in this terminal, so open a regular `claude` session in another terminal and send it a message first.

To move a session you already have open into agent view, run `/bg` inside it, or press `←` on an empty prompt to background it and open agent view in one step. In a fresh session with no messages yet, `/bg` asks you to send a message first, while `←` works right away. The session keeps running and appears as a row alongside the ones you dispatched.

In a regular `claude` session, pressing `←` on an empty prompt opens agent view, and a `←` hint in the footer reports on your background sessions:

* **Hint**: the footer shows `← for agents` for ten seconds after the session opens
* **Waiting count**: while background sessions wait on your input, the same spot counts them, such as `← 2 agents`, or `← 99+ agents` when more than 99 wait. The count refreshes about every ten seconds while the terminal is focused and immediately when focus returns
* **Finished count**: when background sessions finish successfully while none wait on your input, the footer briefly shows how many finished, such as `← 2 done` for two

The waiting count briefly changes color when it goes up or down and when a background session finishes successfully. If you turn on [`prefersReducedMotion`](/docs/en/settings-reference#prefersreducedmotion), you see neither the color change nor the `done` count. In [screen reader mode](/docs/en/accessibility), the `←` hint and its counts are hidden.

### Open agent view by default

To have `claude` with no arguments open agent view instead of a new conversation, turn on a `/config` setting.

**1. Turn on the setting**

In a regular `claude` session, run `/config` and turn on **Open agents view by default**. To skip the menu, set the [`defaultToAgentsView`](/docs/en/settings-reference#defaulttoagentsview) key directly:

```text theme={null}
/config defaultToAgentsView=true
```

**2. Start Claude Code**

Exit the session, then run `claude` with no arguments:

```bash theme={null}
claude
```

Agent view opens in place of a new conversation.

To start a regular session while the setting is on, pass a prompt: `claude "fix the login test"`. To turn the setting off, run `/config defaultToAgentsView=false` in a regular session or in one you attach to from agent view.

## Monitor sessions with agent view

Run `claude agents` to open agent view. It takes over the full terminal and lists every session grouped by state, with pinned sessions and the ones that need you at the top. Each row shows the session's name, current activity, and its age, counted from when the session was created; a finished session's age freezes at how long the run took.

The name is tinted with the color set by [`/color`](/docs/en/commands) in that session, including when you [background a session](#from-inside-a-session) with `←` or `/background`.

By default the list shows every background session you've started, across all your projects. A session working in one repository and another in a different worktree both appear here, regardless of which directory you opened agent view from. To narrow the list to one project, pass `--cwd`:

```bash theme={null}
claude agents --cwd ~/projects/my-app
```

This shows only sessions started under that directory. It still lists a session that has [moved into a worktree](#how-file-edits-are-isolated) under `~/projects/my-app/.claude/worktrees/`.

Interactive sessions you have open in other terminals don't appear until you [background them](#from-inside-a-session). [Subagents](/docs/en/sub-agents) and [teammates](/docs/en/agent-teams) a session spawns aren't listed as separate rows.

```text theme={null}
Pinned
  ✽ clawd walk cycle          Drawing the walk-cycle sprite frames          3m

Ready for review
  ∙ jump physics              Opened PR with collision fix                 #2048  2h

Needs input
  ✻ power-up design           double jump or wall climb?                    1m

Working
  ✽ collision detection       Adding swept-AABB checks to CollisionSystem   2m
  ✢ playtest level 3          all checkpoints cleared ×12                in 4m

Completed
  ✻ title screen              menu, options, and credits done               9m
  ∙ sound effects             14 SFX exported to assets/audio               4h
  … 6 more
```

### Read session state

Each row starts with an icon whose color and animation show the session's state:

| State | Icon shows as | What it means |
| :- | :- | :- |
| Working | Animated | Claude is actively running tools or generating a response |
| Needs input | Yellow | Claude is waiting on something only you can provide: an answer to a question, a permission decision, or another prompt only you can answer, such as a [sandbox](/docs/en/sandboxing) prompt to allow a network host or an MCP server's [request for input](/docs/en/mcp#respond-to-mcp-elicitation-requests). A command that needs an attached terminal, such as `/install-github-app` or the `/mcp` settings list, [holds an unattended session here too](#attach-to-a-session) |
| Idle | Dimmed | The session has nothing to do and is ready for your next prompt |
| Completed | Green | The task finished successfully |
| Failed | Red | The task ended with an error |
| Stopped | Grey | You stopped the session with `Ctrl+X` or `claude stop`, [its process was ended from outside Claude Code](#the-supervisor-process), or [it ended while the background service was off](#sessions-show-as-failed-after-shutdown) |

Separately, the icon's shape has its own meaning:

| Shape | What it means |
| :- | :- |
| `✻` or animated `✽` | The session process is running, or the session needs your input |
| `∙` | The process has exited. You can still peek at the row, and when you reply or press `Enter`, Claude restarts it from its saved conversation |
| `✢` | A [`/loop`](/docs/en/scheduled-tasks) session sleeping between iterations. The row shows its run count and a countdown |

The `#N` or `!N` label that can appear at the right edge of a row is a link to the session's [pull request or merge request](#pull-request-status), not part of the state icon.

The terminal tab title shows the awaiting-input count while agent view is open: `2 awaiting input · claude agents` when sessions need input, or `claude agents` when none do.

To read session state from a script or another program, use [`claude agents --json`](#read-session-state-from-a-script) rather than the files under `~/.claude/jobs/`.

While agent view is open, Claude Code also sends a notification through your configured [terminal notification channel](/docs/en/terminal-config#get-a-terminal-bell-or-notification) when a local background session starts needing your input, finishes, or fails. Sessions that run on a schedule, such as [`/loop`](/docs/en/scheduled-tasks) sessions, notify only when they need your input. Notifications use the same [`preferredNotifChannel` setting](/docs/en/settings-reference#preferrednotifchannel) as the rest of Claude Code and fire the [`Notification` hook](/docs/en/hooks#notification) with the `agent_needs_input` or `agent_completed` type.

Background sessions don't need any terminal open to keep working. A separate [supervisor process](#the-supervisor-process) runs them, so you can close agent view, close your shell, or start a new interactive session and your dispatched work keeps going.

Session state persists on disk through auto-updates and supervisor restarts. Sessions are also preserved when your machine sleeps. Their processes resume on wake and the supervisor reconnects to them instead of treating the time gap as idle. Shutting down still stops running sessions; see [Sessions show as failed or stopped after shutdown](#sessions-show-as-failed-after-shutdown) for how to recover them.

A session that was mid-response when the machine slept can come back unresponsive. When you open a session that has stopped responding, the supervisor restarts its process and the session continues the interrupted response from where it left off.

### Row summaries

The one-line summary in each row is generated by a [Haiku-class model](/docs/en/model-config) so the row can tell you what the session is doing, what it needs, or what it produced without opening the transcript. While a session is actively working, the row text updates at most once every 15 seconds from the session's own recent output without sending a model request, and the model writes a fresh summary when each turn ends.

A working row shows what the session says it's doing, and a blocked row shows the question it's asking. During a long turn, the model also rewrites the summary every few minutes so a busy row doesn't keep showing an outdated one. The summary text fills the row's remaining width; open the [peek panel](#peek-and-reply) to read a sentence the terminal edge clips.

When the list is [grouped by directory](#organize-the-list), the summary opens with the session's state as a colored word, such as `Needs input · double jump or wall climb?`. In the default state grouping, the group header already names the state, so the row shows only the summary.

#### Cost of row summaries

The end-of-turn summary and each mid-turn rewrite are one short request through your normal provider, billed and handled under the same [data usage terms](/docs/en/data-usage) as the session itself. On a third-party provider or gateway, summaries use the model you set in [`ANTHROPIC_DEFAULT_HAIKU_MODEL`](/docs/en/model-config#environment-variables). With it unset, they use your provider's model for background tasks: see [Amazon Bedrock](/docs/en/amazon-bedrock#4-pin-model-versions), [Google Cloud's Agent Platform](/docs/en/google-vertex-ai#5-pin-model-versions), [Microsoft Foundry](/docs/en/microsoft-foundry#4-pin-model-versions), or your [gateway](/docs/en/llm-gateway-protocol#requests-and-defaults-by-connection-method).

### Pull request status

When a session [opens a pull request](#how-file-edits-are-isolated), Claude Code adds a label at the right edge of the row, linked to the pull request:

* Claude Code writes the label as `#1234` for a pull request and as `!1234` for a GitLab merge request.
* Claude Code emits the link even when it can't detect hyperlink support, for example over SSH or tmux. Set [`FORCE_HYPERLINK=0`](/docs/en/env-vars) to render the label as plain text.
* After you send a follow-up to the session, Claude Code keeps the label while the row returns to live progress.

A session that works on an existing pull request is linked to it the same way. Claude Code finds the pull request differently depending on the command Claude runs:

* When Claude edits, comments on, closes, or marks a pull request ready with `gh`, Claude Code links the pull request that the command's own output names. A `gh` command whose captured output names no pull request doesn't create a link; `gh pr merge` is the common case, because it prints its result only to an interactive terminal.
* When Claude checks a pull request out with `gh pr checkout` or pushes to a branch, Claude Code looks the branch up with `gh pr view` and links its open pull request.
* The pull request doesn't need to exist yet when Claude pushes: Claude Code retries the branch lookup after up to five later `git`, `gh`, `glab`, or `curl` commands run in the same directory, so a pull request created after the push, including one Claude creates through the GitHub REST API, links when a retry finds it.

When a session is linked to more than one pull request, the label shows a count instead, such as `3 PRs`, colored by the open pull request that most needs attention. Open the [peek panel](#peek-and-reply) to see them all.

A GitHub pull request's number is colored by its status:

| Color | Pull request status |
| :- | :- |
| Yellow | Waiting on checks or review, or checks failed |
| Green | Checks passed and no review is blocking |
| Purple | Merged |
| Grey | Draft or closed |

For a task that ends in a pull request, check this label for the result: review and merge the pull request when its number turns green.

### Peek and reply

Press `Space` on a selected row to open the peek panel. It opens with the sentence the row truncates at the terminal edge, and which sentence that is depends on the session's state:

* A session that's waiting on you: the exact question it's asking, above the reply input
* A finished session: its result
* A working session: its full status sentence

Any pull requests linked to the session are listed next. One more line appears below them for a session that's waiting on you or running in safe mode:

* A line such as `waiting 3m`: how long the session has been waiting on you. The age at the right edge of the row is a different number: it counts from when the session started
* `safe mode · customizations are off`: this session runs with [your customizations turned off](/docs/en/debug-your-config#test-against-a-clean-configuration) because you started it from your shell with `claude --bg --safe-mode`. You can leave it as it is. To continue the conversation with your customizations back on, run [`claude stop <id>`](#manage-sessions-from-the-shell) and then [`claude --resume`](/docs/en/sessions#resume-a-session), both in your shell

Most of the time the peek panel is enough and you don't need to open the full transcript.

Type a reply in the peek panel and press `Enter` to send it to that session. Prefix a reply with `!` to send a Bash command instead. What happens to the reply depends on the session and on what you send:

* A session that's working: `/model`, `/effort`, `/rename`, and `/usage` run right away. Other replies join the session's [message queue](/docs/en/interactive-mode#queue-messages-while-claude-works) instead of interrupting the response, and take effect [when queued input does](/docs/en/interactive-mode#when-claude-code-sends-what-you-queued). Other [commands](/docs/en/commands) wait for the turn to end, even ones that run as soon as you type them at a session's own prompt
* A reply that is exactly `/stop`: stops the session at once instead of being delivered to it, whether the session is working or waiting on you
* A [shell job](#run-a-shell-command): the reply, `/stop` included, goes to the command's terminal as typed input

When the session is waiting on you, how you answer from the peek panel depends on what it's waiting for:

* A question with predefined choices: the panel lists the choices by number. With the reply input empty, press a choice's number to fill it in, then `Enter` to send it, or type your own answer instead
* A question without predefined choices: type your answer. When the empty input shows a suggested reply, press `Tab` to fill it in and edit it before sending
* A permission prompt or another dialog, such as a [sandbox](/docs/en/sandboxing) prompt or an MCP server's [request for input](/docs/en/mcp#respond-to-mcp-elicitation-requests): replying doesn't answer it. To answer the dialog, attach with `→` while the reply input is empty

When a [`PermissionRequest`](/docs/en/hooks#permissionrequest) or [`PreToolUse`](/docs/en/hooks#pretooluse) hook returns output Claude Code can't validate for the call the session is asking about, the row shows the hook event and `hook output invalid:` with the validation error before the pending request's text. For a hook that fails another way, the row says the hook failed. The session still waits on the same request.

When a reply can't be delivered, the error message says whether it was saved. A reply prefixed with `!` or `/` is never saved. Claude Code sends a saved reply as the session's next prompt the next time you restart the session; send any other reply again.

With [voice dictation](/docs/en/voice-dictation) enabled in [hold mode](/docs/en/voice-dictation#hold-to-record), hold your push-to-talk key while the reply input is focused to dictate a reply instead of typing it. The same works in the dispatch input at the bottom of agent view.

Use `↑` and `↓` to peek at adjacent sessions without closing the panel, or `→` to attach.

### Attach to a session

Press `Enter` or `→` on a selected row to attach. Agent view is replaced by the full interactive session. When you attach, Claude posts a short recap of what happened while you were away.

While you're attached, [commands](/docs/en/commands), keyboard shortcuts, and features all work, with the exceptions below. A [`/ship` or `/steward` watch](/docs/en/ship-command-troubleshooting#a-session-setting-blocks-a-watch) doesn't start in a background session. On Linux, the [`/desktop` command](/docs/en/desktop#coming-from-the-cli) isn't available in a background session.

> [!NOTE]
>
> If you send [`/mcp`](/docs/en/mcp) or `/install-github-app` to a background session and its row shows text like `open this session to manage MCP servers`, press `Enter` on the row to attach. Then type the command again at the session's prompt. To manage a server without attaching, send `/mcp reconnect <server>`, `/mcp enable <server>`, or `/mcp disable <server>` from the [peek panel](#peek-and-reply).

Attached sessions always render in [fullscreen mode](/docs/en/fullscreen), regardless of your `tui` setting, because a background session has no terminal scrollback to append to. Scroll with `PgUp`, `PgDn`, or the mouse wheel, and press `Ctrl+O` for transcript mode. Your terminal's native scroll and tmux copy mode show only the current viewport, the same as when you run any fullscreen application.

Press `←` on an empty prompt, or run `/exit`, to detach and return to agent view, whether you opened the session from agent view or with `claude attach <id>` from your shell.

`←` also detaches while the [`/btw` overlay](/docs/en/interactive-mode#side-questions-with-%2Fbtw) is open. Requires Claude Code v2.1.257 or later. A side question that's still answering keeps running while you're away. The next time you attach, the overlay reopens with it, or with its answer.

`Ctrl+Z` also detaches but goes back to where you started instead: agent view if you attached from there, or your shell if you ran `claude attach`. Use `Ctrl+Z` when a dialog has focus and isn't responding to `←`.

`Ctrl+C` keeps its standard interrupt behavior while attached: it cancels a running response or `!` shell command rather than detaching. Pressing `Ctrl+C` twice on an empty prompt detaches.

Detaching never stops a background session: `←`, `Ctrl+Z`, `/exit`, and double `Ctrl+C` or double `Ctrl+D` all leave it running. If you detach while a `/loop` is waiting for its next iteration, the loop keeps running and that iteration starts on schedule without you. To stop the loop before you detach, see [Stop a loop](/docs/en/scheduled-tasks#stop-a-loop). To end a session from inside it, run `/stop`.

#### Switch sessions without leaving the terminal

To switch sessions without leaving the terminal, press `←` on an empty prompt in a session you started in that terminal. The session moves to the background, and agent view opens with its row selected.

You can then open another session, go back, or exit:

* Select a row and press `Enter` to open that session.
* Press `Esc` to undo the switch and return to the conversation. If you see `Still starting`, press `Esc` again in a moment.
* Press `Ctrl+C` twice to exit to your shell.

If a tool is running when you press `←`, Claude Code waits up to about ten seconds for it to finish, then moves the session, and Claude continues the response there. Press `←` again to move the session right away. Claude Code waits longer while a [foreground subagent](/docs/en/sub-agents#run-subagents-in-foreground-or-background) is running or a permission prompt needs your answer.

If you see `Backgrounding cancelled`, do what the message says, then press `←` again.

Some work stops when the session moves:

* **A shell command Claude is running in the foreground**: it stops, and Claude may run it again in the background session. To keep it running, press `Ctrl+B` to [turn it into a background command](/docs/en/interactive-mode#background-bash-commands) while Claude Code is still waiting.
* **Foreground subagents**: they restart from the beginning if you press `←` again while they're running.
* **A prompt or `!` shell command you enter as the session moves, or a prompt still waiting on [hooks](/docs/en/hooks)**: it stops or isn't sent. To send it again, open the session and press `↑` at its prompt to bring the text back.

You can turn this shortcut off with the [`leftArrowOpensAgents`](/docs/en/settings-reference#leftarrowopensagents) setting in `/config`.

### Organize the list

Agent view groups sessions so the ones that need input are at the top, with `Ready for review` and `Needs input` above `Working` and `Completed`. These group names don't map one-to-one to the [states](#read-session-state) above: a session moves to `Ready for review` when it has an open pull request that needs review or has failing checks, and `Completed` collects finished, failed, and stopped sessions together.

Press `Ctrl+S` to group by directory instead. Your choice persists across runs.

Within a group:

* Press `Ctrl+T` to pin a session to the top and [keep its process running](#the-supervisor-process) while idle
* Press `Shift+↑` or `Shift+↓` to reorder sessions
* Press `Ctrl+R` to rename a session
* Press `Enter` on a group header to collapse it, except while a [filter](#filter-sessions) is active, when every group stays expanded
* Press `Ctrl+X` to stop a session and `Ctrl+X` again within two seconds to delete it from the list, or `Esc` to dismiss the confirmation without deleting. The second press deletes the session even when the stop attempt fails, for example because the [background service isn't responding](#agent-view-says-the-background-service-did-not-respond). In that case the confirmation stays active for another two seconds, and the delete ends the session's process itself

Press `Ctrl+X` on a group header to delete every session in that group after confirmation, except any that Claude Code [refuses to delete](#delete-a-session-after-claude-code-refuses). See [What deleting a session removes](#what-deleting-a-session-removes) for what happens to each session's worktree. The conversation transcript stays on your local machine, available through `claude --resume`.

Completed sessions that don't fit on screen fold into a `… N more` row. The `Completed` group fills the vertical space left after the live groups. On a short terminal, the header compacts to a single summary line so sessions that are working or need input stay visible.

#### Bring back a past session

To bring a session back, type `/resume` in the [dispatch input](#dispatch-an-agent-from-agent-view). A picker opens with past sessions of the repository you opened agent view from, newest first, including sessions you deleted from the list. Sessions that already have a row aren't listed. Press `Enter` to resume the selected session as a background session, so it rejoins the list as a row.

`/resume` fails with `isn't available in agent view` when:

* `/resume` names an id or a search term
* the view is scoped with `--cwd`
* the view was started with [`--safe-mode`](/docs/en/cli-reference#cli-flags)
* the view was opened with a flag such as `--permission-mode` or `--settings`

If you typed anything after `/resume`, retype without it. If you used one of those flags, run `claude agents` in your shell without it, then type `/resume` alone.

### Filter sessions

Start the dispatch input with one of these filters to narrow the list as you type:

| Filter | Shows |
| :- | :- |
| `a:<name>` | Sessions running the named agent |
| `s:<state>` | Sessions in the given state, such as `s:working`, or under the given group header, such as `s:ready` for `Ready for review`. `s:blocked` lists everything waiting on you |
| `n:<text>` | Sessions whose name or first prompt contains the text, such as `n:login`. Requires Claude Code v2.1.287 or later |
| `o:<text>` | Sessions whose result contains the text, such as `o:merged`. A bare `o:` lists every session that has reported a result |
| A pull or merge request number, such as `#1234`, or its URL | The session working on that pull request or merge request |
| Any other URL | The session whose first prompt contained that URL |

To combine filters, start with `a:`, `s:`, `n:`, or `o:` and add more, separated by spaces. The list shows the sessions that match all of them. For example, `s:blocked a:reviewer` lists the `reviewer` sessions that are waiting on you.

While a filter is active, groups you collapsed expand to show their matches and a match is selected, so pressing `Enter` opens it. Clear the input to remove the filter, and those groups collapse again.

### Keyboard shortcuts

Press `?` in agent view to see shortcuts in context. The table below summarizes them.

| Shortcut | Action |
| :- | :- |
| `↑` / `↓` | Move between rows |
| `PgUp` / `PgDn` | Move up or down by a screenful of rows |
| `Home` / `End` | Jump to the first or last row |
| `Enter` | Attach to the selected session, or submit the input's text if it isn't a [filter](#filter-sessions) |
| `Space` | Open or close the peek panel for the selected session |
| `Shift+Enter` | Insert a newline in the dispatch input, [as in the main prompt](/docs/en/terminal-config#enter-multiline-prompts) |
| `Ctrl+Enter` | Dispatch and attach immediately, in terminals where the `?` overlay lists `ctrl+enter to start and open` |
| `→` | Attach to the selected session |
| `Alt+1`..`Alt+9` | Attach to session 1–9 in the focused session's directory |
| `Tab` | On an empty input, browse all subagents. Otherwise apply the highlighted suggestion |
| `Ctrl+S` | Switch grouping between state and directory |
| `Ctrl+T` | Pin or unpin the selected session |
| `Ctrl+F` | Find sessions by name, with the [`n:` filter](#filter-sessions) |
| `Alt+↑` / `Alt+↓` | Jump to the previous or next group header |
| `Ctrl+R` | Rename the selected session |
| `Ctrl+G` | Open the dispatch prompt in your `$VISUAL` or `$EDITOR` |
| `Ctrl+J` | Insert a newline in the dispatch input |
| `Ctrl+X` | Stop the session; press again within two seconds to delete it |
| `Shift+↑` / `Shift+↓` | Reorder the selected session |
| `Esc` | Close the peek panel, clear the input, or exit. On Claude Code v2.1.323 or later, clearing a prompt takes two presses. When you opened agent view by backgrounding your session with `←`, the final `Esc` returns to that conversation instead of exiting. With [vim editor mode](/docs/en/interactive-mode#vim-editor-mode) on, pressing `Esc` in the input switches from INSERT to NORMAL mode and keeps your text, as in the main prompt |
| `Ctrl+Y` | In the dispatch input, restore the text you last cleared, or removed with `Ctrl+K`, `Ctrl+U`, or `Ctrl+W`. When agent view exits, that text is gone |
| `Ctrl+C` | Clear the input; press twice to exit. While text on screen is selected, the press clears the selection instead, copying it first unless [selecting already copied it](/docs/en/settings-reference#copyonselect) |
| `Ctrl+D` | Delete the character after the cursor. On Claude Code v2.1.311 or later, press twice on an empty dispatch input to exit |
| `?` | Show shortcuts |

The shortcuts that have an action in the [`Agents` context](/docs/en/keybindings#agents-actions) follow your [`keybindings.json`](/docs/en/keybindings). So does `Ctrl+G`, through the `Chat` context's `chat:externalEditor` binding.

## Dispatch new agents

You can dispatch new background sessions from agent view, send or copy an existing interactive session to the background, or start one directly from the shell.

### Dispatch an agent from agent view

Type a prompt in the input at the bottom of agent view and press `Enter` to start a new background session. The session is named automatically from the prompt; rename it later with `Ctrl+R`.

The automatic name is a short label written by a [Haiku-class model](/docs/en/model-config). If you [rename the session](/docs/en/sessions#name-your-sessions) later, the new name appears on its row.

Paste an image into the prompt to include a screenshot or diagram with the task.

Pasted text longer than 800 characters or more than three lines collapses to a `[Pasted text #N]` placeholder so the input stays on one line; the full text is sent when you dispatch. To review or edit the collapsed text before dispatching, paste the same text again and the placeholder expands back into the input.

Prefix or mention parts of the prompt to control how the session starts:

| Input | Effect |
| :- | :- |
| `<agent-name> <prompt>` | If the first word matches a custom [subagent](/docs/en/sub-agents) name, that subagent runs as the session's main agent |
| `@<agent-name>` | Mention a custom subagent anywhere in the prompt to run it as the main agent |
| `@<repo>` | Mention a repository to run the session there. See [Dispatch to a specific directory](#dispatch-to-a-specific-directory) for which repositories are listed |
| `/<command>` | Suggest [skills](/docs/en/skills) and [commands](/docs/en/commands) to dispatch as the prompt |
| `! <command>` | Run a shell command as a background job instead of starting a Claude session. The job appears as a row you can attach to, watch, and detach from |
| `#<number>` or a pull or merge request URL | If a session is already working on that pull request or merge request, Claude Code selects its row instead of dispatching a new session |

A small set of commands run in agent view itself instead of dispatching:

* `/exit` and `/quit` close agent view
* `/logout` signs you out
* `/model`, `/effort`, and `/fast` set [what the sessions you dispatch next start with](#set-the-model-effort-and-fast-mode). `/effort` and `/fast` require Claude Code v2.1.299 or later.
* `/login` opens the sign-in dialog so you can sign in again without attaching to a session
* A bare `/resume`, or its `/continue` alias, opens a picker of the repository's past sessions to [bring one back](#bring-back-a-past-session) as a background session

Skills, your own commands, and prompt-expanding built-ins such as `/init` are sent to a new background session as its first prompt. The hint `isn't available in agent view` means the built-in command you entered didn't run. To run it, [attach to a session](#attach-to-a-session) and enter it there. Everything you typed stays in the input next to the hint so you can edit it.

Packaging a recurring task as a [skill](/docs/en/skills) lets you start the same workflow from agent view repeatedly without retyping the prompt.

When the same `@name` matches both a subagent and a sibling repository, the subagent takes precedence. The bare first-word match also applies, so a prompt that happens to begin with one of your subagent names dispatches that subagent rather than treating the word as plain text. Use the `@` form when you want to be explicit, or start the prompt with a different word to avoid the match.

#### Dispatch to a specific directory

A new session runs in the directory you opened agent view from. To target a different directory, use any of these:

* Open `claude agents` in that directory.
* Open `claude agents` in a parent directory and mention a child repository with `@<repo>` in the prompt. Typing `@` lists these targets:

  * Git repositories one level below the launch directory
  * The registered [git worktrees](/docs/en/worktrees) of the repository you launched from that live inside its directory tree, such as the ones Claude creates under `.claude/worktrees/`, labeled with their checked-out branch
  * Any directory that already has a session in the list

  A directory whose name contains a space isn't listed.
* From the shell, `cd` into the directory and run `claude --bg "<prompt>"`.

When agent view is grouped by directory, dispatching sends the prompt to the selected row's directory, so you can select a group and dispatch into it without retyping the path.

### Send or copy a session to the background

Two commands move work from the session you're in to the background: `/background` sends the current conversation there and frees your terminal, and `/fork` sends a copy while you keep working where you are.

#### Send the session to the background

Run `/background` or its alias `/bg` to move the current conversation into a background session. Pass a prompt such as `/bg run the test suite and fix any failures` to give one more instruction first. If Claude is responding when you run `/bg`, the response continues in the background session.

> [!NOTE]
>
> While a [`/ship` or `/steward` watch](/docs/en/ship-command) is on, `/bg` leaves the session in the foreground and prints the reason. See [Messages during a watch](/docs/en/ship-command-troubleshooting#messages-during-a-watch).

If you exit a session while some kinds of background work are running, such as subagents or workflows, a `Background work is running` dialog warns that the work stops. Choose `Move to background and exit` to background the session the same way `/background` does and return to your shell. The option isn't shown when agent view is [turned off](#turn-off-agent-view).

If a different background session on the list already has the conversation's name, Claude Code numbers the new row's name, such as `my-session (2)`, and leaves the existing row's name alone. To rename the new row, select it in agent view and press `Ctrl+R`.

#### Copy the session with /fork

Run `/fork` to copy the current conversation into a new background session while the original keeps running. The copy starts with everything in the conversation up to that point; see the bullets below for where the copy runs. It also carries over the model, permission mode, effort level, and any directories or "don't ask again" permission grants you added during the session. The copy appears as its own row in agent view.

After the fork, the two conversations are independent: nothing the copy does enters the original conversation on its own, though in sessions where [cross-session messaging](/docs/en/cross-session-messaging) is enabled, either session's Claude can explicitly message the other.

When [agent view is turned off](#turn-off-agent-view), `/fork` starts a [forked subagent](/docs/en/sub-agents#fork-the-current-conversation) instead of copying the session.

##### Prompt the copy and open its session

Pass a prompt such as `/fork open a draft pull request with the work so far` and the copy starts working on it immediately. Without a prompt the copy waits for its first instruction: select its row in `claude agents` and press `Space` to send one, or run `claude attach <id>`. The selected row shows `space to send it a prompt` while it waits.

The `/fork` confirmation is one line showing the copy's state, such as `session running`, the name of its agent-view row, and its session ID for `claude attach`. Click the name to switch into the copy: this session moves to the background, the same as pressing `←`, and agent view opens the copy's session.

##### Where the copy runs

Except when the copy [edits in place](#how-file-edits-are-isolated), Claude Code instructs it to create a worktree of its own before making code changes. Outside a git repository, only a copy moved out of a hook-created worktree gets the instruction; with no [`WorktreeCreate` hook](/docs/en/hooks#worktreecreate), the copy edits in place. A copy moved out of your worktree is also told never to edit, run commands in, or enter that worktree, whatever the isolation setting.

Where the copy starts depends on where the current session is running:

* Like any dispatched session, the copy [moves into its own worktree before editing files](#how-file-edits-are-isolated). In that case the confirmation doesn't mention where the copy runs.
* When your session moved into its linked [worktree](/docs/en/worktrees) after it started, the copy starts back where the session was before the move and, unless it [edits in place](#how-file-edits-are-isolated), makes its code changes in a worktree of its own there. When your worktree is checked out on a branch, that instruction also tells a copy whose task builds on your work to base its new branch on yours, since your branch stays checked out in your worktree. The confirmation ends with `runs in the origin tree`.
* When you launched the session inside a linked worktree of a repository that has a main working tree, the copy starts in that main working tree, with the same worktree-of-its-own rule but no branch instruction. The confirmation ends with `runs in the origin tree` here too.
* A session launched inside a worktree of a bare-repository layout has no main working tree to return to, so the copy stays where it is, and the confirmation ends with `edits this checkout`. The same note appears when worktree isolation is [turned off](#how-file-edits-are-isolated) in a session that isn't inside a linked worktree, because the copy then edits the files you have open.

##### Sessions that can't be forked

Sessions started with launch flags the copy wouldn't inherit, such as a replaced system prompt or a `--tools` allowlist, can't be forked; Claude Code says so instead of making a partial copy. A session dispatched from agent view forks normally: the copy is launched with the same [agent definition](/docs/en/sub-agents) and appended instructions as the session it came from.

#### What carries over when you background

When you background the session, each kind of in-flight background work either carries over to the background session, continues only when Claude relaunches it there, or stops:

* **Carries over**: running background shell commands, backgrounded subagents, and scheduled tasks you created with [`/loop`](/docs/en/scheduled-tasks) keep running in the background session. A subagent moves together with everything it started, so it carries over only when all of that work can move too. An MCP task on a remote server [can also carry over](/docs/en/mcp#exit-clear-or-resume-while-an-mcp-task-runs).
* **Continues only when Claude relaunches it**: a running [dynamic workflow](/docs/en/workflows). If the workflow hasn't continued when you check on the background session, [ask Claude to relaunch it](#dynamic-workflows-when-you-background).
* **Stops**: work that can't move to the background session, such as a running [monitor](/docs/en/tools-reference#monitor-tool). When any such work is running, Claude Code shows the `Background this session?` dialog so you can confirm before it stops the work. A backgrounded subagent that owns a monitor stops along with the monitor.

Configuration flags from the original launch carry through to the backgrounded session, so its MCP servers, settings, and fallback model remain in effect:

* `--mcp-config` and `--strict-mcp-config`
* `--settings`
* `--setting-sources`
* `--add-dir`
* `--plugin-dir`
* `--fallback-model`
* `--allow-dangerously-skip-permissions`

Directories you added during the session with [`/add-dir`](/docs/en/permissions#additional-directories-grant-file-access-not-configuration) also carry through. Carrying `--allow-dangerously-skip-permissions` keeps `bypassPermissions` reachable in the backgrounded session, but it doesn't grant anything new: the mode still needs your [acceptance of the bypass disclaimer](/docs/en/permission-modes#skip-all-checks-with-bypasspermissions-mode) on record.

##### Dynamic workflows when you background

If a [dynamic workflow](/docs/en/workflows) hasn't continued after you backgrounded its session, ask Claude to [relaunch the workflow](/docs/en/workflows#resume-after-you-leave-the-session). The run continues only when Claude relaunches it in the background session, and Claude Code can ask you to approve that relaunch first. The session's conversation shows a notice that the workflow `could not be resumed`.

When Claude relaunches the workflow, any of its subagents that were still running when you backgrounded the session start over and spend their tokens again. If you press `←` or run `/background` while any are still running, the `Background this session?` dialog says how many. To let them finish first, choose `Stay`.

### Dispatch an agent from your shell

Pass `--bg` or its long form `--background` to start a session that goes straight to the background:

```bash theme={null}
claude --bg "investigate the flaky SettingsChangeDetector test"
```

The prompt is the positional argument, not a `-p` value. Claude Code rejects `--bg` combined with `-p` or `--print` before any session is created, because `--print` never starts the interactive session that `claude agents` attaches to.

If you run `claude --bg` from a terminal in a directory you haven't [trusted](/docs/en/permissions#project-allow-rules-and-workspace-trust), the workspace trust dialog appears first and the session starts once you accept. If you decline, Claude Code exits without starting a session. Where no dialog can appear, such as in a script, the command exits with a [`Workspace not trusted`](/docs/en/errors#workspace-not-trusted-when-dispatching-a-background-session) error instead.

To run a specific [subagent](/docs/en/sub-agents) you have defined, such as a `code-reviewer`, as the session's main agent, combine `--bg` with `--agent`:

```bash theme={null}
claude --agent code-reviewer --bg "address review comments on PR 1234"
```

If the name doesn't match any of your subagents, the launch fails: Claude Code prints a `no agent named` warning and still reports the session as backgrounded, but the session exits immediately with an `--agent '<name>' not found` error.

When the backgrounded session later resumes or restarts, Claude Code restores the agent and its tool restrictions; for its system prompt, see [System prompt flags in resumed conversations](/docs/en/cli-reference#system-prompt-flags-in-resumed-conversations). It searches the session's own directory for the agent first, provided you've [trusted that workspace](/docs/en/permissions#project-allow-rules-and-workspace-trust), so a project-scoped agent still loads when the session is resumed from another directory. If the agent no longer exists, the session continues with the default tools and its transcript opens with a [warning naming the agent](/docs/en/errors#session-agent-no-longer-available).

To continue an existing conversation in the background, pass its full session ID with `--resume`:

```bash theme={null}
claude --resume 1f0e2c9a-6d0b-4c11-9f39-2a77c1d4e8b5 --bg "pick up where you left off and finish the migration"
```

On Claude Code v2.1.257 or later, Claude Code either continues that session under the same ID, or starts a copy under a new ID and prints a `note:` line explaining why it couldn't continue in place. When the session continues in place, `claude agents` shows one row for it.

When you combine `--bg` with `--continue`, a bare `--resume`, or `--resume` with a name or file path, Claude Code always starts such a copy. Add `--fork-session` to start a copy on purpose, without the note.

Pass `--name` to set the session's display name in agent view instead of the auto-generated one:

```bash theme={null}
claude --bg --name "flaky-test-fix" "investigate the flaky SettingsChangeDetector test"
```

After backgrounding, Claude prints the session's short ID and the commands for managing it. When the service that hosts background sessions isn't already running, `--bg` may first print `Starting background service…` above this output. When you pass `--name`, the name appears after the short ID:

```text theme={null}
backgrounded · 7c5dcf5d · flaky-test-fix
  claude agents             list sessions
  claude attach 7c5dcf5d    open in this terminal
  claude logs 7c5dcf5d      show recent output
  claude stop 7c5dcf5d      stop this session
```

#### Prompts that contain `--bg`

A prompt that mentions `--bg` or `--background` is delivered as typed, and so is a reply of `--bg` that you send to a background session. For example, this command starts one background session, and the second `--bg` is part of its prompt:

```bash theme={null}
claude --bg "find out why --bg sessions are slow to start on this machine"
```

Claude Code reads a whole argument as the flag only where a flag can stand: before any bare `--` separator and not where another flag expects its value. Put the flag first, as in `claude --bg "<prompt>"`.

Where the position is ambiguous, such as after a run of combined short flags, Claude Code starts nothing. It exits with [`Couldn't tell whether --bg is a flag or text here`](/docs/en/errors#couldnt-tell-whether-bg-is-a-flag-or-text) instead.

#### Run a shell command

To run a shell command as a background job instead of a Claude session, pass `--exec`. The following example runs `pytest -x` as a background job:

```bash theme={null}
claude --bg --exec 'pytest -x'
```

From agent view, dispatch the same kind of job by typing `!` as the first character of the dispatch input: the `!` shows as a prefix, everything after it is the command, and `Enter` starts the job.

The command runs as a PTY-backed job and appears as a row in agent view, with the most recent line of output as its status. A shell job runs the command in place of Claude, so no model is invoked and the output isn't sent to any session.

To see the output, attach to the row, press `Space` to peek without attaching, or run `claude logs <id>` from your shell. The captured output stays in memory and isn't written to disk. The row and its output clean up automatically about five minutes after the command exits, so read it before then if you need the result.

### How file edits are isolated

When you dispatch a background session from agent view or start one with `claude --bg`, the session starts in your working directory. Before editing files, Claude moves the session into an isolated [git worktree](/docs/en/worktrees) under `.claude/worktrees/`, so parallel sessions can read the same checkout but each writes to its own. Once the session is in its worktree, Claude Code [enforces worktree isolation](/docs/en/worktrees#how-claude-code-enforces-isolation) for the session and for any subagents it spawns.

Claude skips the worktree when:

* You [moved a session you already had open to the background](#from-inside-a-session) with `←` or `/background`. That session keeps editing files where it was already working
* The session is already inside a linked git worktree
* The file that Claude is editing is inside a linked git worktree, such as one that the session or its subagent created with `git worktree add`
* The working directory isn't a git repository and no [`WorktreeCreate` hook](/docs/en/hooks#worktreecreate) is configured
* The write is outside the working directory

To turn off worktree isolation for a repository where git worktrees are impractical, set [`worktree.bgIsolation`](/docs/en/settings-reference#worktree-bgisolation) to `"none"`. Background sessions then edit your working copy directly without moving into a worktree first. Add the setting to the project's `.claude/settings.json`:

```json theme={null}
{
  "worktree": {
    "bgIsolation": "none"
  }
}
```

Outside a git repository, sessions write to the working directory directly and aren't isolated from each other, so avoid dispatching parallel sessions that edit the same files. If you use a different version control system, configure a [`WorktreeCreate` hook](/docs/en/worktrees#non-git-version-control) and Claude isolates edits the same way it does for git.

When the hook fails in a directory that isn't a git repository, Claude skips isolation for that directory and edits the working directory in place. In a session that Claude isolates, the `Edit`, `Write`, and `NotebookEdit` tools refuse main checkout paths under the current directory until Claude moves the session into its worktree.

To find a session's worktree path, attach and check its working directory.

A [subagent](/docs/en/sub-agents) the background session spawns inherits the session's working directory. Once the session is in a worktree, the subagent's file edits land in that worktree rather than in your working copy. To give a subagent its own separate worktree instead, set [`isolation: worktree`](/docs/en/sub-agents#supported-frontmatter-fields) in its frontmatter or pass `isolation: "worktree"` when spawning it.

When a background session has made code changes in a worktree Claude entered, Claude Code instructs Claude to preserve the work before finishing, so it survives if you delete the session and its worktree:

* **Commit and push**: Claude commits without asking, and pushes the branch when the repository has a remote.
* **Draft pull request**: Claude opens one when the task calls for it, and the [`#N` label](#pull-request-status) appears on the row.
* **Your git instructions take precedence**: if the task, `CLAUDE.md`, or [memory](/docs/en/memory) says you handle committing or pushing yourself, Claude leaves git to you.

Whatever the task, Claude ends the job with a report saying what it did and where the work is: a path, a branch, a pull request, or the answer itself.

#### What deleting a session removes

Delete a session with `Ctrl+X` twice in [agent view](#organize-the-list) or with [`claude rm`](#manage-sessions-from-the-shell). The session disappears from the list, unless Claude Code [refuses to delete it](#delete-a-session-after-claude-code-refuses). Its transcript stays on your machine, available through `claude --resume`.

What happens to a worktree Claude created for the session:

* Agent view removes it, including uncommitted changes, so commit what you want to keep first.
* `claude rm` keeps it, along with the session row, when it has uncommitted changes.

One reason Claude Code refuses to delete a session is [unpushed commits in its worktree](/docs/en/errors#worktree-has-commits-that-are-not-pushed-anywhere). To keep those commits, push them before you delete the session.

Some worktrees stay on disk, whether you use agent view or `claude rm`:

* If you created a worktree yourself and started the session from inside it, the worktree stays on disk for you to keep or remove.
* If a worktree directory Claude created inside your repository no longer has its `.git` file, the directory stays on disk for you to remove. The worktree's branch stays in the repository, so you keep the commits on that branch.
* If you see `worktree kept because session <id> also uses it`, another session shares the worktree. The session you deleted leaves the list, and the worktree stays on disk with its uncommitted changes. To remove the worktree, wait until the other session finishes, commit and push what you want to keep, then delete that session too.

##### Delete a session after Claude Code refuses

When Claude Code refuses to delete a session because of its worktree, follow the message it shows. If the message names unpushed commits, see [Worktree has commits that are not pushed anywhere](/docs/en/errors#worktree-has-commits-that-are-not-pushed-anywhere).

##### Resolve a `Worktree not removed` message

A `Worktree not removed` message means Claude Code or your [`WorktreeRemove` hook](/docs/en/hooks#worktreeremove) didn't finish removing the session's worktree. Push any commits and copy out any files you want to keep, then follow the message.

##### Resolve a `files that weren't checked against a repository` message

This message from `claude rm` means files remain in a worktree directory that isn't inside any git repository or that a [`WorktreeCreate` hook](/docs/en/hooks#worktreecreate) manages. Copy out any files you want to keep.

The following table shows how to clear the directory with and without worktree hooks:

| Your case | What to do |
| :- | :- |
| No `WorktreeCreate` hook manages the directory | To discard the files, press `Ctrl+X` twice on the session's row in agent view. Or remove the directory yourself, then run `claude rm <id>` again |
| A `WorktreeCreate` hook manages the directory, and you have a [`WorktreeRemove` hook](/docs/en/hooks#worktreeremove) | To try removing the directory with your hook, press `Ctrl+X` twice on the session's row in agent view. Or remove the directory yourself, then run `claude rm <id>` again |
| A `WorktreeCreate` hook manages the directory, and you have no `WorktreeRemove` hook | Remove the directory yourself, then run `claude rm <id>` again |

### Set the model, effort, and fast mode

In agent view, type `/model`, `/effort`, or `/fast` in the [dispatch input](#dispatch-an-agent-from-agent-view) and press `Enter`, and the sessions you dispatch afterward start with what you set. Your choice stays with that agent view window and isn't saved to a settings file. `/effort` and `/fast` require Claude Code v2.1.299 or later, as does `/model` typed with nothing after it.

Give the value after the command, or type the command alone to choose one from a list:

* **Model**: `/model <name>`, for example `/model opus`
* **[Effort level](/docs/en/model-config#adjust-effort-level)**: `/effort` with `low`, `medium`, `high`, `xhigh`, or `max`, for example `/effort high`. To start sessions in [ultracode](/docs/en/workflows#let-claude-decide-with-ultracode), open agent view from your shell with [`claude agents --effort ultracode`](#dispatch-defaults) instead; the dispatch input doesn't accept `/effort ultracode`
* **Fast mode**: `/fast on` or `/fast off`. First use `/model` to pick one of the [models that support fast mode](/docs/en/fast-mode). A session you dispatch starts in fast mode only if fast mode is [available to you](/docs/en/fast-mode#requirements). To check whether new sessions get fast mode, read the hint under the dispatch input, not the agent view header.

To undo a choice, give `default` as the value, for example `/effort default`.

The following example dispatches one session on Opus and the next on Sonnet:

```text theme={null}
/model opus
refactor auth
/model sonnet
run the test suite
```

Each background session can run on a different model. To override it for one session:

* From the shell, pass `--model` with `claude --bg`.
* Attach to a running session and run `/model` to switch. A pick from the picker, or a typed `/model <name>`, saves as your default for new sessions unless you press `s` in the picker for a session-only switch. A session-only switch persists if the session is respawned.
* Dispatch a [subagent](/docs/en/sub-agents) that sets `model` in its frontmatter, by starting the prompt with its name or mentioning `@name`. While a `/model` choice in the dispatch input applies, the subagent's `model` isn't used, so enter `/model default` there. If you launched with [`claude agents --model`](#dispatch-defaults), the subagent's isn't used either, so run `claude agents` in your shell without `--model`.

### Permission mode, model, and effort

A background session takes its settings, provider, permission mode, model, and effort from where and how you dispatched it. The subsections below cover each source, and what persists when the supervisor restarts the session.

#### Settings and provider

A background session reads its [settings](/docs/en/settings) from the directory it runs in, the same as if you had started `claude` there with the [configuration flags it carried over](#what-carries-over-when-you-background). This includes [`env` values](/docs/en/settings-reference#env) in project settings, so an `ANTHROPIC_MODEL` or provider variable set there applies to every background session in that directory.

A background session also runs with the `PATH` of the shell you dispatched it from, so the commands it runs find the same tools your terminal does. It keeps that shell's cloud provider selection too, such as `CLAUDE_CODE_USE_BEDROCK` or `CLAUDE_CODE_USE_VERTEX`, along with its `ANTHROPIC_DEFAULT_*_MODEL` aliases and any [`CLAUDE_CODE_EXTRA_BODY`](/docs/en/env-vars) override you exported there.

#### LLM gateway

If you route Claude Code through an [LLM gateway](/docs/en/llm-gateway), put the gateway variables in a settings file's `env` block rather than exporting them in your shell, and background sessions read them with the rest of their settings. [Set in a settings file](/docs/en/llm-gateway-connect#set-in-a-settings-file) shows the block and which settings file to use for the credential.

If you export a gateway `ANTHROPIC_BASE_URL` only in your shell instead, it reaches a background session, together with the `ANTHROPIC_CUSTOM_HEADERS` and credential you exported with it, only when the [supervisor](#the-supervisor-process) was itself started from a shell that exported the same gateway, and only in these cases:

* You background your own session with `←` or `/background`
* You dispatch a session into the directory you're in
* You wake a stopped session in the directory you're in by attaching or replying to it
* You restart a session in the directory you're in with [`claude respawn`](#manage-sessions-from-the-shell)

Claude Code forwards a gateway in front of a cloud provider. If the shell you dispatch from selects the provider and exports its gateway endpoint with its auth-bypass flag, Claude Code forwards the endpoint-and-flag pair to the session under the conditions that apply to `ANTHROPIC_BASE_URL`, together with `ANTHROPIC_CUSTOM_HEADERS`. For example, export `CLAUDE_CODE_USE_VERTEX=1` with `ANTHROPIC_VERTEX_BASE_URL` and `CLAUDE_CODE_SKIP_VERTEX_AUTH=1`, and Claude Code forwards that endpoint and flag.

Claude Code applies a forwarded gateway to that session's running process only and never writes it to disk.

#### Permission mode

* **Backgrounded with `/bg` or `←`**: Claude Code keeps the [permission mode](/docs/en/permissions) the session was in, so one you switched to `acceptEdits` or `auto` stays there after detaching
* **Dispatched from `claude agents` started in a shell, or with `claude --bg`**: the new session starts the way a new `claude` session in that directory would, unless you dispatched it from an agent view you opened with [dispatch defaults](#dispatch-defaults). [Which permission mode a session starts in](/docs/en/permission-modes#which-mode-a-session-starts-in) lists the order

For a session you dispatch from an agent view opened with `←`, Claude Code takes the permission mode from the first of these that applies:

1. The target directory's [`permissions.defaultMode`](/docs/en/settings-reference#permissions-defaultmode). `auto` and `bypassPermissions` [take effect only from managed settings, a `--settings` file, or `~/.claude/settings.json`](/docs/en/settings-reference#permissions-defaultmode). Claude Code refuses a `defaultMode` from the project's `.claude/settings.json` or `.claude/settings.local.json` that selects a more permissive mode than the session you came from was in.

   For example, if you dispatch from a plan-mode session into a directory whose `.claude/settings.json` sets `defaultMode` to `acceptEdits`, the new session starts in plan mode. If you move that `defaultMode` to `~/.claude/settings.json`, the new session starts in `acceptEdits` mode.

2. The permission mode of the session you came from.

   If that session was in `bypassPermissions` mode, the new session can start in Manual mode instead, with the notice `Bypass permissions was requested at launch and ignored`. That happens when your acceptance of the bypass disclaimer is only in `.claude/settings.local.json` or a `--settings` file. Continue in Manual mode, or [add that acceptance to `~/.claude/settings.json`](/docs/en/permission-modes#bypass-permissions-ignored-in-a-background-session).

Permissiveness runs plan, then Manual and `dontAsk`, then `acceptEdits` and auto, which each count as more permissive than the other, then `bypassPermissions`.

#### Dispatch defaults

To set defaults for every session you dispatch from agent view, pass any of `--permission-mode`, `--model`, `--effort`, or `--agent` when opening it:

```bash theme={null}
claude agents --permission-mode plan --model opus --effort high
```

`--effort` here accepts the same values as the [top-level `--effort` flag](/docs/en/cli-reference#cli-flags), including `ultracode`.

`--agent` sets the [subagent](/docs/en/sub-agents) used when a dispatch prompt doesn't name one, either with `@name` or as the first word. It defaults to the [`agent` setting](/docs/en/settings-reference#agent) if one is set, otherwise the built-in catch-all `claude` agent. Naming a subagent in the dispatch input overrides both.

`claude agents` also accepts `--dangerously-skip-permissions` as shorthand for `--permission-mode bypassPermissions`, and `--allow-dangerously-skip-permissions` to make `bypassPermissions` available in each dispatched session's `Shift+Tab` cycle without starting in that mode. Both match the [top-level CLI flags](/docs/en/cli-reference).

Pass `--restricted` to start every session you dispatch from the view in [restricted mode](/docs/en/cli-reference#cli-flags), as if each were launched with the top-level `--restricted` flag. Requires Claude Code v2.1.248 or later.

A background session started in `bypassPermissions` mode needs your [acceptance of the bypass disclaimer](/docs/en/permission-modes#skip-all-checks-with-bypasspermissions-mode) on record, since that mode lets a session you aren't watching act without approval. Passing `--dangerously-skip-permissions` or `--permission-mode bypassPermissions` to `claude agents` shows the same disclaimer when you haven't accepted it before, and accepting applies `bypassPermissions` to the sessions you launch from the view. Passing `--allow-dangerously-skip-permissions` shows the same disclaimer too, and accepting makes `bypassPermissions` available in the `Shift+Tab` cycle of those sessions without starting them in it.

#### What persists across restarts

The permission mode, model, and effort you chose for a background session, along with the [configuration flags it carries](#what-carries-over-when-you-background), all persist when the supervisor later [stops and restarts](#the-supervisor-process) its process. A model or effort you changed mid-session with `/model` or `/effort` is kept too.

If the session took its effort from your settings rather than from `--effort` or `/effort`, Claude Code reads your settings again each time it starts a process for the session. After you edit the saved effort in `settings.json`, the change reaches sessions you background with `←` or `/bg`, and their later restarts. The saved effort is the [`effortLevel`](/docs/en/settings-reference#effortlevel) key or a [`modelSettings`](/docs/en/settings-reference#modelsettings) entry.

Claude Code also keeps a name you set with [`/rename`](/docs/en/commands) or `Ctrl+R` across that restart, so you can still run [`claude --resume <name>`](/docs/en/sessions#name-your-sessions) to reach the session.

A prompt you stashed with [`Ctrl+S`](/docs/en/interactive-mode#general-controls) while attached is kept with the session too. Reopen the session after its process was stopped or restarted, and press `Ctrl+S` to restore the stashed text. Pasted content in the stash doesn't survive the restart.

### Settings, plugins, and MCP servers

Agent view accepts the same configuration flags as `claude` for loading settings, plugins, MCP servers, and additional directories. Agent view applies `--settings`, `--setting-sources`, and `--plugin-dir` to itself and passes every configuration flag through to the sessions you dispatch from it, so a plugin or MCP server you load this way is available in those sessions.

| Flag | Effect |
| :- | :- |
| [`--settings <file-or-json>`](/docs/en/settings) | Override settings for agent view and dispatched sessions |
| [`--setting-sources <sources>`](/docs/en/cli-reference#cli-flags) | Load only the named settings sources, in agent view and dispatched sessions |
| [`--add-dir <path>`](/docs/en/permissions#additional-directories-grant-file-access-not-configuration) | Grant file access to an additional directory |
| [`--plugin-dir <path>`](/docs/en/plugins/create#load-a-directory-or-archive-for-one-session) | Load a plugin from a local directory |
| [`--mcp-config <file-or-json>`](/docs/en/mcp) | Load MCP servers from a config file or JSON string |
| `--strict-mcp-config` | Skip the MCP servers configured in places such as `.mcp.json`, and load the ones you pass with `--mcp-config`. See [Exclusive control with managed-mcp.json](/docs/en/managed-mcp#exclusive-control-with-managed-mcp-json) for what the flag does under a managed MCP file |

Repeat `--add-dir`, `--plugin-dir`, or `--mcp-config` once per value. `claude agents` doesn't support the space-separated form, such as `--add-dir a b c`.

You can place `--settings`, `--setting-sources`, and `--plugin-dir` before or after `agents`. Keep `--add-dir` and `--mcp-config` after `agents`: if you place either before `agents`, [`claude agents --json`](#manage-sessions-from-the-shell) fails with an `unknown option` error.

The following example opens agent view with a settings override and one extra directory:

```bash theme={null}
claude agents --settings ./ci-settings.json --add-dir ../shared-lib
```

`--settings` accepts a file path or an inline JSON string. A file path must point to an existing file; Claude Code exits with a `Settings file not found` error if it doesn't.

## Manage sessions from the shell

Every background session has a short ID you can use from the shell. The ID is printed when you start a session with `claude --bg`, and each session's ID is its directory name under `~/.claude/jobs/`. These commands are useful for scripting or when you don't want to open agent view.

| Command | Purpose |
| :- | :- |
| `claude agents` | Open agent view |
| `claude agents --cwd <path>` | Open agent view scoped to sessions started under `<path>` |
| `claude agents --json` | Print sessions as a JSON array and exit. See [List sessions as JSON](#list-sessions-as-json) |
| `claude attach <id\|name>` | Attach to a session in this terminal |
| `claude logs <id\|name>` | Print the session's recent output |
| `claude stop <id>` | Stop a session. Also accepts `claude kill` |
| `claude respawn <id>` | Restart a session, running or stopped, for example to pick up an updated Claude Code binary. A session that has a saved conversation resumes it |
| `claude respawn --all` | Restart running sessions, for example to move them onto an updated Claude Code binary |
| `claude rm <id>` | Remove a session from the list, along with a worktree Claude created for it when that's safe to delete. If Claude Code refuses to delete the session because of its worktree, see [Delete a session after Claude Code refuses](#delete-a-session-after-claude-code-refuses). The conversation transcript stays on your local machine and remains available through `claude --resume` |
| `claude rm <id> --discard-unpushed <commit>@<worktree-id>` | Try again to delete a session and discard its worktree, after Claude Code refused because of unpushed commits. Copy the command from the `claude rm` message that offers it; see [Worktree has commits that are not pushed anywhere](/docs/en/errors#worktree-has-commits-that-are-not-pushed-anywhere). Requires v2.1.260 or later |
| `claude rm <id> --force-remove-worktree <worktree-id>` | Try again to delete a session and remove its worktree directory anyway, after Claude Code refused because it couldn't remove the worktree. Copy the command from the `claude rm` message that offers it; see [Resolve a `Worktree not removed` message](#resolve-a-worktree-not-removed-message). Requires v2.1.268 or later |
| `claude daemon status` | Print the [supervisor's](#the-supervisor-process) state, version, socket directory, and worker count |
| `claude daemon logs` | Follow the supervisor's log file, [`~/.claude/daemon.log`](#where-state-is-stored), printing new lines as they arrive until you press `Ctrl+C` |
| `claude daemon stop --any` | Stop the supervisor process and the background sessions it hosts. Pass `--keep-workers` to leave background sessions running for [the next supervisor](#the-supervisor-process) to reconnect to. The next `claude agents` or `claude --bg` starts a fresh supervisor |

`claude attach` and `claude logs` can take part of a session's name in place of the ID, as in `claude logs "auth refactor"`. `claude attach` opens a session by name only while its process is running, so pass the ID instead to restart a stopped session. Passing a name requires Claude Code v2.1.290 or later.

### List sessions as JSON

`claude agents --json` prints these sessions as a JSON array and exits:

* Sessions with a running process. If you share `~/.claude` between several machines or containers, a running session [can be missing](/docs/en/claude-directory#cleaned-up-automatically).
* Background sessions in the `working` or `blocked` state that have no running process.

Add `--all` to also include completed background sessions, and `--cwd <path>` to limit the list to sessions started under that directory.

Each entry describes one session:

| Field | Present | Description |
| :- | :- | :- |
| `cwd`, `kind`, `startedAt` | Always | The working directory, `interactive` or `background`, and the start time in Unix milliseconds |
| `id` | Background sessions | Short ID, usable with `claude attach`, `claude logs`, and `claude stop` |
| `state` | Background sessions | One of `working`, `blocked`, `done`, `failed`, or `stopped`. See [Read session state from a script](#read-session-state-from-a-script) for what each value means |
| `pid`, `status` | While the process is alive | Process ID and one of `busy`, `waiting`, or `idle` |
| `waitingFor` | When `status` is `waiting` | What the session is blocked on: `permission prompt` for an approval, `input needed` for a question from Claude or an MCP server's input request, `sandbox request`, `worker request`, or `dialog open` |
| `sessionId`, `name` | When set | `sessionId` is the full session UUID, usable with [`claude --resume`](/docs/en/sessions). For an interactive session you haven't named, `name` is [one that Claude Code assigns](/docs/en/sessions#name-your-sessions) |

### Read session state from a script

`claude agents --json` is the supported way to read session state from outside Claude Code, for example from a status bar, a scheduler, or another Claude session that supervises background work. Poll `claude agents --json --all`, which keeps listing sessions whose process has exited, and read each entry's `state`, `status`, and `waitingFor`.

| `state` | What it means |
| :- | :- |
| `working` | A turn is running, or the session is between steps of work it drives on its own, such as a [`/loop`](/docs/en/scheduled-tasks) iteration or a wait on CI. `status` tells you whether its process is `busy` right now |
| `blocked` | The session is waiting on you: a question it asked, a permission or sandbox decision, an error only you can clear such as an expired login, or its first prompt if you started it without one. When the wait is an open prompt in a live process, `waitingFor` names it |
| `done` | The last turn finished what you asked for and the session is ready for your next prompt, whether or not its process is still alive |
| `failed`, `stopped` | The task ended with an error, or the session was stopped |

A session that finished its turn and is waiting for your next instruction reads `done`, not `blocked`. `blocked` always means the session needs something from you before it can continue.

The files under `~/.claude/jobs/<id>/` are not a stable interface. Values that a session or another program writes to `state`, `detail`, `tempo`, or `needs` are replaced on the next update.

If you want a session to report progress in its own words, have it write a file of its own, for example under `$CLAUDE_JOB_DIR/tmp`, instead of editing `state.json`.

## How background sessions are hosted

Claude Code treats every session listed in agent view as a background session, whether or not you're currently attached to it. By contrast, a session started by running `claude` directly is tied to that terminal and ends when it closes, unless you [send it to the background](#from-inside-a-session).

To check which kind of session you're in, run [`/status`](/docs/en/commands). The `Session kind` row reads `background job · attached` or `background job · unattended` in a background session, depending on whether a terminal is attached, and `interactive` in any other session.

### The supervisor process

The supervisor is a background service that runs your background sessions so they keep working after you close agent view or your terminal. Claude Code starts it the first time you background a session or open agent view.

Each session is its own Claude Code process under the supervisor, and what happens to that process depends on the session's state:

* **Working, paused on a permission prompt or other dialog, or attached**: the process keeps running. A running subagent, workflow, monitor, or [MCP task](/docs/en/mcp#exit-clear-or-resume-while-an-mcp-task-runs) counts as working, and so does a pending [session-scoped scheduled task](/docs/en/scheduled-tasks), such as a `/loop` wakeup.
* **Finished or waiting for your next message, and unattached for an hour or more**: the supervisor can stop the process to free resources. The conversation stays on disk, and the next time you attach or reply, the session resumes where it left off. Pin a session with `Ctrl+T` to keep its process running.
* **Exited unexpectedly while the supervisor is running**: the supervisor can restart the process. If you `kill` a session that you backgrounded with `←` or `/background`, the supervisor doesn't restart it. To restart a session yourself, select its row and press `Enter`.
* **After an auto-update**: the supervisor restarts itself onto the new version and moves idle sessions over in the background.
* **The supervisor itself stops**, for example because its process was ended from outside Claude Code: on macOS and Linux, your sessions stop unless a new supervisor connects within about a minute. To start one, run `claude agents` in your shell. After that minute, see [Keep sessions running after the supervisor stops](#keep-sessions-running-after-the-supervisor-stops).

When a session's process stops or restarts, the background shell commands and background subagents Claude started in it carry over to its next process. A dynamic workflow [continues only when Claude relaunches it](#dynamic-workflows-when-you-background). Running monitors and shell commands a subagent started stop with the process.

To stop carried-over commands and subagents, [delete the session](#what-deleting-a-session-removes). To have a session's process stop the commands it started instead of carrying them over, set [`CLAUDE_CODE_DISABLE_BG_EXIT_HANDOFF`](/docs/en/env-vars#variables) to `1`.

The supervisor and its sessions authenticate with the same stored credentials as your interactive sessions. For which settings and shell variables reach a session, including `PATH`, see [Settings and provider](#settings-and-provider). For gateway endpoints, see [LLM gateway](#llm-gateway).

#### Keep sessions running after the supervisor stops

If agent view prints this notice as it exits, no [supervisor](#the-supervisor-process) is running:

```text theme={null}
Background sessions still running will stop in about a minute. Run 'claude agents' to keep them.
```

Run `claude agents` in your shell within that minute to start a new supervisor and keep your sessions running.

If the minute passes first, the sessions stop, but their saved conversations stay on disk. To restart a session from its saved conversation, [attach](#attach-to-a-session) or [reply](#peek-and-reply) to it, as described under [Sessions show as failed or stopped after shutdown](#sessions-show-as-failed-after-shutdown).

### Where state is stored

Session state is stored under your Claude Code config directory. If you set [`CLAUDE_CONFIG_DIR`](/docs/en/env-vars), the supervisor uses that directory instead of `~/.claude` and runs as a separate instance with its own sessions.

| Path | Contents |
| :- | :- |
| `~/.claude/daemon.log` | Supervisor log |
| `~/.claude/daemon/roster.json` | List of running background sessions, used to reconnect after a restart |
| `~/.claude/jobs/<id>/state.json` | Per-session state shown in agent view. Read it through [`claude agents --json`](#read-session-state-from-a-script) instead of parsing the file |
| `~/.claude/jobs/<id>/tmp/` | Per-session scratch directory. Claude's `Write` and `Edit` calls here don't prompt for permission. Removed when the session is deleted |

Each background session has the `CLAUDE_JOB_DIR` environment variable set to its `~/.claude/jobs/<id>` directory, so shell commands the session runs can write temporary files to `$CLAUDE_JOB_DIR/tmp` without colliding with parallel sessions.

To inspect this state without reading the files directly, run `claude daemon status`. It reports whether the supervisor is reachable, its process ID and version, the socket directory, and how many background sessions are live.

The command also warns when the running supervisor is on a different version than the `claude` you invoked, which happens after an update the supervisor hasn't restarted into yet. The warning shows both versions and tells you to run `claude daemon stop --any` to pick up the new version.

### Turn off agent view

To turn off background agents and agent view entirely, set the `disableAgentView` [setting](/docs/en/settings) to `true` or set the `CLAUDE_CODE_DISABLE_AGENT_VIEW` environment variable. Administrators can enforce this through [managed settings](/docs/en/managed-settings).

## Troubleshooting

### `claude agents` lists subagents instead of opening agent view

If `claude agents` prints a count followed by your configured subagents and then exits, agent view is unavailable in your environment. Run `claude update` to install the latest version.

If agent view still doesn't open after updating, check whether it has been [turned off](#turn-off-agent-view) by a setting or environment variable.

### Agent view opens with no sessions

Before you dispatch your first session, agent view shows the empty section headers with a description under each, plus a one-line explanation above the input, in place of the session list. Type a prompt in the input at the bottom and press `Enter` to dispatch your first session.

### Backgrounding shows a `Background this session?` dialog

When you press `←` to background a session, a `Background this session?` dialog means the session has in-flight background work that would stop or be interrupted:

* **Work that can't move**: the session has work that can't move to the background session, such as a running [monitor](/docs/en/tools-reference#monitor-tool). The dialog names the background work Claude Code would stop and, separately, counts the tasks that carry over.
* **A workflow with running subagents**: a [dynamic workflow](/docs/en/workflows) still has subagents running. Those subagents stop if you background anyway, and the dialog says how many. They start over from the beginning when Claude [relaunches the workflow in the background session](#dynamic-workflows-when-you-background).
* **Automatic artifact replies**: Claude is [replying to comments on an artifact on its own](/docs/en/artifacts#let-claude-reply-to-comments-on-its-own). Those replies stop if you background anyway.

Run `/tasks` to see everything that's running, then confirm to background anyway or choose `Stay` to let the work finish first. See [What carries over when you background](#what-carries-over-when-you-background) for which kinds of work carry over and which Claude Code stops.

### The conversation says a background agent `was carried into this session and not resumed`

This notice names a background [subagent](/docs/en/sub-agents) that isn't running in this session.

Claude sees the notice and replies on its own. If you still need that subagent's work after reading Claude's reply, ask Claude for it.

### Prompt rejected as too short

The dispatch input expects a task description, not a conversational opener. A prompt shorter than four characters is rejected with a `Too short` hint so a stray keystroke doesn't start a session. Describe what you want the session to do, such as `investigate the flaky checkout test`.

### Sessions show as failed or stopped after shutdown

Shutting down or restarting your machine stops running background sessions. To see those sessions once the machine is back on, run `claude agents` in your shell.

After a shutdown, a session shows as `Needs input` in these cases:

* Claude had ended its turn in the background and was waiting for you to answer, fix, or retry something
* After a turn like that, you had attached and typed your answer, and Claude was still working on that answer

For any other running session, what agent view shows depends on how long ago it last made progress:

* Within 48 hours, the session shows as failed. Attach or reply to it and it restarts from its saved conversation. To pick the interrupted work back up, send it a reply asking it to continue.
* Past 48 hours, such as after the machine was off for days, the session shows as stopped with `ended while the background service was off`.

  To resume the session's saved conversation, press `Enter` on the row, then press `Enter` again when the footer offers to `resume this session`. You can also reply to the session or run `claude attach <id>`.

When [transcript cleanup](/docs/en/settings-reference#cleanupperioddays) has removed a stopped session's saved conversation, Claude Code refuses to open the row: the message says there is nothing to resume. `claude rm <id>` deletes the row, unless [Claude Code refuses](#what-deleting-a-session-removes), and `claude respawn <id>` runs its original prompt again. See [This session's saved conversation is no longer on disk](/docs/en/errors#this-sessions-saved-conversation-is-no-longer-on-disk).

### Opening a session says the conversation is already open

These messages mean another Claude Code process on this machine has the stopped session's saved conversation open, so agent view and `claude attach` won't open the session:

* `Can't open — this session is running in`: another process has the conversation open, such as a `claude -p` run or a terminal where you resumed it. Continue the conversation where it's running. Otherwise, exit that process or let it finish, then open the session again.
* `This conversation is already open in another running Claude session`: another background session has the conversation open. Use that session, or stop it and open this session again.

Claude Code saves a reply you typed with the refused attempt, except one prefixed with `!` or `/`, and sends it the next time the session starts.

### Opening a session says it has no saved transcript

When you open a session that you [backgrounded from another conversation](#from-inside-a-session) and that stopped before it ran a turn of its own, Claude Code resumes that conversation. If Claude Code can't find the conversation, it refuses to open the session:

* `claude attach` prints `This session has no saved transcript`.
* Agent view shows a `restart this session fresh` hint below the session list.

Press `Enter` on the same row again to restart the session with an empty conversation, or run `claude respawn <id>` from the shell.

See the [error reference](/docs/en/errors#this-session-has-no-saved-transcript) for details.

### The terminal host died or the session stopped responding

The [supervisor](#the-supervisor-process) runs each background session's terminal in its own host process. When that process dies or stops responding, Claude Code shows the reason and offers a restart; in both cases the conversation is saved and the restart resumes it. The [error reference](/docs/en/errors#terminal-host-process-died) quotes the full messages.

Claude Code never restarts a row running a [shell command](#run-a-shell-command), from `Enter` or from `claude attach`, because that would run the command again; the row's message and `claude attach` both say the command isn't run again.

### A session fails before starting with a `possibly low memory` note

When a background session's process exits before it finishes starting and the host is low on memory, the row's status names the exit and adds `possibly low memory — free some up and retry`.

> [!NOTE]
>
> The note is a hypothesis, not a confirmed cause. Claude Code adds it only when the process exited silently, without writing an error and without being stopped by a signal, and the host reported low memory at that moment. When the process did write an error before exiting, the row shows that error instead.

Free up memory on the host, then press `Enter` on the row, and press it again if [the footer asks](#opening-a-session-says-it-has-no-saved-transcript). The [supervisor](#the-supervisor-process) starts a new process for the session. When memory stays low, the supervisor also [stops idle sessions](#the-supervisor-process) to free resources on its own, and stops idle pinned sessions too if stopping the others freed nothing.

### Agent view says the background service did not respond

If attaching, peeking, or `claude logs` reports that the background service did not respond, the supervisor process has likely stalled. Stop it and let the next `claude agents` start a fresh one. To keep your background sessions running through the restart, pass `--keep-workers`:

```bash theme={null}
claude daemon stop --any --keep-workers
```

Next, run `claude agents` in your shell to start a new supervisor. On macOS and Linux, do so within about a minute of the old one ending, or the sessions [stop without a supervisor](#the-supervisor-process). If you saw `stopped` but the same error returns, and you're on macOS or Linux with Claude Code older than v2.1.300, run `claude update`, then both commands again.

If the stop command instead printed one of these four messages, the old process wasn't stopped. Do what the matching row says in your shell, then run `claude agents`:

| Message contains | Platform | Action |
| :- | :- | :- |
| `could not be verified as the daemon, so it was not signalled` | All | Find out which program has that process ID. If it's your own supervisor, stop it; leave any other program alone. Then delete `~/.claude/daemon.lock`. |
| `is still running after SIGKILL` | macOS, Linux | Wait for the process to exit. If it never does, restart your computer. |
| `was not sent SIGKILL` | macOS, Linux | Run the stop command again. If the process remains, check it with `ps -ww -o args= -p <pid>`: Claude Code started with `daemon` is a supervisor, so run `kill -9 <pid>`. Leave anything else; if `claude agents` then can't start a supervisor, delete `~/.claude/daemon.lock`. |
| `supervisor (pid=<pid>) is still running` | Windows | End the process with `taskkill /PID <pid>` |

### A background session shows `Not logged in`

If a background session shows [`Not logged in`](/docs/en/errors#not-logged-in) while interactive sessions authenticate normally, confirm you have run `/login` or configured an API key, then stop the [supervisor](#the-supervisor-process):

```bash theme={null}
claude daemon stop --any --keep-workers
```

Within [about a minute](#the-supervisor-process) of stopping it, run `claude agents` in your shell to start a fresh supervisor. If you authenticate with an environment variable such as `CLAUDE_CODE_OAUTH_TOKEN`, run `claude agents` from a shell where the variable is set. Then run [`claude respawn <id>`](#manage-sessions-from-the-shell) to restart the session, and resend your message.

### A background session shows `No LLM gateway`

If a background session shows [`No LLM gateway`](/docs/en/errors#no-llm-gateway-opened-from-another-folder), it didn't get your gateway `ANTHROPIC_BASE_URL`, so its requests fail. Claude Code withheld it because you dispatched, woke, or restarted the session from a directory other than the folder the message names.

You see the message, for example, after you dispatch into a repository with [`@<repo>`](#dispatch-to-a-specific-directory) or wake a stopped session by running `claude attach` from another directory. To give the session your gateway, pick the fix that matches where your gateway is set:

* **You exported the gateway in your terminal**: in a terminal where you've exported the gateway variables, `cd` to the folder the message names and run the message's [`claude respawn <id>`](#manage-sessions-from-the-shell) command.
  * The gateway reaches the session only when the [supervisor](#the-supervisor-process) was itself started from a shell that exported the same gateway. If the supervisor wasn't, restart it from the terminal where you ran the respawn command, as [Dispatch fails with `Could not resolve authentication method`](#dispatch-fails-with-could-not-resolve-authentication-method) describes, then run that command again.
* **You used agent view in a project whose settings set the gateway**: put `ANTHROPIC_BASE_URL` and its credential in [a settings file's `env` block](/docs/en/llm-gateway-connect#set-in-a-settings-file). Use `~/.claude/settings.json`, or `.claude/settings.local.json` in the session's own project, both of which a respawned session reads. Then run [`claude respawn <id>`](#manage-sessions-from-the-shell) in your shell from any directory to restart this session on the gateway.

### Background sessions can't read Desktop, Documents, or Downloads on macOS

On macOS, the background session host runs as its own process and requests access to protected folders separately from your terminal. If a background session reports `Operation not permitted` when reading `~/Desktop`, `~/Documents`, `~/Downloads`, or another protected location, grant access in System Settings under Privacy & Security > Files and Folders, or enable Full Disk Access for the entry.

In either list, look for an entry named Claude Code, or one named for the path or file name of the `claude` binary. That file name can be a version number such as `2.1.316`. If `Operation not permitted` returns after Claude Code updates, look for a new entry, such as one named for the new version. If one is there, grant it access.

### Background sessions can't reach local-network hosts on macOS

On macOS 15 and later, a command that works in your terminal can fail with `connect: no route to host` in a background session that lacks Local Network permission. If macOS asks for permission to find devices on local networks, click **Allow**, then have that session run the command again.

### A session is slow to respond after attaching

If you see a `Session is starting` note after you attach, wait for the [supervisor](#the-supervisor-process) to restart the session's process. To keep a session responsive, [pin it](#organize-the-list) in agent view with `Ctrl+T`.

### `.claude/worktrees/` is filling up

Deleting a session in agent view removes the worktree Claude created for it, but [some worktree directories stay on disk](#what-deleting-a-session-removes). Directories git no longer recognizes don't appear in `git worktree list`, so remove those yourself.

List leftover entries with `git worktree list` in the project directory and remove each with `git worktree remove <path>`. If git refuses, see [Clean up subagent and background-session worktrees](/docs/en/worktrees#clean-up-subagent-and-background-session-worktrees).

## Limitations

Agent view is in research preview with the following limitations:

* **Rate limits apply**: background sessions consume your subscription usage the same as interactive sessions, so running ten agents in parallel uses quota roughly ten times as fast as running one.
* **Sessions are local**: background sessions run on your machine. They are preserved across sleep but stop if the machine shuts down.
* **Claude-created worktrees are deleted with the session in agent view**: commit changes before deleting a session that edited files in its own worktree. [Some worktrees stay on disk](#what-deleting-a-session-removes).

## Related resources

For other ways to run Claude in parallel, and for passing findings between the sessions you run, see:

* [Run agents in parallel](/docs/en/agents): compare agent view with subagents, agent teams, and worktrees
* [Cross-session messaging](/docs/en/cross-session-messaging): have your sessions pass findings to each other
* [Agent teams](/docs/en/agent-teams): coordinate multiple sessions that message each other
* [Use Claude Code in the cloud](/docs/en/claude-code-on-the-web): run sessions in a managed cloud environment instead of locally
* [Projects](/docs/en/claude-projects): have Claude coordinate parallel cloud sessions from one conversation and tell you which need you

## Version history

Agent view has evolved quickly during research preview. If you are on an older Claude Code version, some behavior on this page may differ; in particular, `claude agents` rejects flags it doesn't yet support with an `unknown option` error. The table below lists when each flag and behavior was added.

| Version | Change |
| - | - |
| v2.1.337 | You can open agent view with one press of `←` right after you empty the prompt or move through prompt history. Before this release, you pressed it a second time to confirm. |
| v2.1.331 | A [`/ship` or `/steward` watch](/docs/en/ship-command-troubleshooting#a-session-setting-blocks-a-watch) doesn't start in a background session. Before this release, one can start there. |
| v2.1.331 | [`/background`](#send-the-session-to-the-background) doesn't move a session to the background while a `/ship` or `/steward` watch is on. Before this release, the session moves and the watch ends. |
| v2.1.323 | In agent view's input, [`Ctrl+Y`](#keyboard-shortcuts) restores cleared text. |
| v2.1.299 | [`/effort` and `/fast` in the dispatch input](#set-the-model-effort-and-fast-mode) set the effort level and fast mode for the sessions you dispatch next. `/model`, `/effort`, or `/fast` typed with no value opens a picker. |
| v2.1.299 | Claude Code [reads `--bg` and `--background` as the flag](#from-your-shell) only before any bare `--` separator and outside another flag's value, and refuses an ambiguous position instead of guessing. Before this release, a prompt or reply of `--bg` or `--background` to a background session could be taken for the flag. That could start new background sessions over and over instead of delivering the text. |
| v2.1.296 | A prompt or `!` shell command that you enter [as the session moves to the background](#switch-sessions-without-leaving-the-terminal) is stopped or left unsent, and its text is kept in prompt history. Before this release, the response or command kept running where you could no longer see it, and a prompt sent right after `←` could run a second time unseen. A prompt typed while `SessionStart` hooks were still running was lost: not sent, and not in prompt history. |
| v2.1.295 | `Ctrl+C` at the idle prompt of an [attached background session](#attach-to-a-session) leaves the pending wakeup of a [self-paced `/loop`](/docs/en/scheduled-tasks#let-claude-choose-the-interval) alone, so pressing it twice detaches and the loop keeps running. `Esc` at that prompt [stops the self-paced loop](/docs/en/scheduled-tasks#stop-a-loop) and shows a `Pending wakeup cancelled` notice. Before this release, the first `Ctrl+C` could end a self-paced loop without saying so, and `Esc` didn't stop one that had moved to the background with the session. |
| v2.1.295 | On macOS and Linux, when `claude agents` exits while no [supervisor](#keep-sessions-running-after-the-supervisor-stops) is running, it doesn't start a new one on its own. Running sessions then stop about a minute later unless you run `claude agents` again, and agent view can print a notice saying so as it exits. Before this release, the exiting `claude agents` started a new supervisor. |
| v2.1.295 | On macOS with the native installer, background sessions that restart together after an update run their host processes from the same `~/.local/share/claude/ClaudeCode.app` folder. Before this release, those processes could run from the binary's own path instead. macOS can list that path as a separate entry, so the [folder-access prompts](#background-sessions-can’t-read-desktop-documents-or-downloads-on-macos) could come back after an update. |
| v2.1.290 | [`claude attach` and `claude logs`](#manage-sessions-from-the-shell) can take part of a session's name in place of the ID. |
| v2.1.290 | `/model`, `/effort`, `/rename`, and `/usage` sent as a [peek reply](#peek-and-reply) to a working session run right away. |
| v2.1.290 | A [peek reply](#peek-and-reply) that can't be delivered is no longer saved for the next restart when it starts with `/`, or when it answers a question with predefined choices while the session's process is running. |
| v2.1.288 | `Ctrl+F` finds sessions by name, and `Alt+↑` / `Alt+↓` jump between group headers. Both, and `Ctrl+R`, can be [rebound](/docs/en/keybindings#agents-actions). |
| v2.1.287 | The [`n:<text>` filter](#filter-sessions) finds sessions by name or first prompt. While any filter is active, groups you collapsed expand to show their matches and the first match is selected, so `Enter` opens it. |
| v2.1.287 | A command sent as a [peek reply](#peek-and-reply) runs when the session's current turn ends, including the commands that run as soon as you type them at a session's own prompt. A reply that is exactly `/stop` stops the session at once. |
| v2.1.281 | A [`--setting-sources`](/docs/en/cli-reference#cli-flags) restriction [carries over](#what-carries-over-when-you-background) to a session you background with `←` or `/bg` and to the sessions you dispatch from agent view. Before this release, the spawned session loaded every settings source. |
| v2.1.281 | `claude --bg`, and the commands that restart a session, check workspace trust for the session's directory first. From a terminal in that directory, [the trust dialog appears](#from-your-shell) if you haven't accepted it; where no dialog can appear, such as in a script, the command exits with a [`Workspace not trusted`](/docs/en/errors#workspace-not-trusted-when-dispatching-a-background-session) error. |
| v2.1.274 | After an auto-update, an agent view you've been away from for about an hour can relaunch itself onto the new build. When it does, it keeps the [dispatch defaults](#dispatch-defaults) you opened it with: `--model`, `--effort`, `--permission-mode`, `--allow-dangerously-skip-permissions`, and `--agent`. Before this release, the relaunched view kept only `--cwd` and configuration flags such as `--settings` and `--mcp-config`, so sessions you dispatched afterward started without those defaults. |
| v2.1.274 | When a [delete is refused](#what-deleting-a-session-removes) because git or your `WorktreeRemove` hook couldn't remove the worktree, a checked-out submodule that Claude Code verifies has no uncommitted changes to tracked files doesn't block the offer to delete again and remove the directory anyway. Uncommitted work inside a checked-out submodule counts as uncommitted changes, and the message names the submodule. Before this release, any submodule checkout in the worktree blocked the offer, with a message saying the worktree contains a nested repository. |
| v2.1.268 | When a [delete is refused](#what-deleting-a-session-removes) because git or your `WorktreeRemove` hook couldn't remove the worktree, the message names the cause, including how a hook ended and the start of its stderr. For a linked worktree under the repository's `.claude/worktrees/` with no uncommitted changes to tracked files, no nested repository inside it, and no other session's record naming it, deleting the session again removes the directory anyway, from agent view or with `claude rm <id> --force-remove-worktree <worktree-id>`. Before this release, the row showed only `worktree could not be removed (WorktreeRemove hook failed)` or git's error, the hook's stderr went only to the debug log, and deleting again was refused the same way. |
| v2.1.268 | After the first `←` shows `Press ← again to open agents`, or `Press ← again to go back to agents` in an attached session, [the first press that comes at least a second later switches](#switch-sessions-without-leaving-the-terminal), even when quicker presses in between were ignored. Before this release, each ignored press restarted the wait, so pressing `←` again at a steady pace didn't switch until you paused for over a second. |
| v2.1.260 | When you [background a session](#from-inside-a-session), your other sessions' [agent listing](/docs/en/cross-session-messaging#see-which-sessions-claude-can-reach) shows the conversation once, as its background session, and their messages to it no longer reach the terminal you moved it from. Before this release, that terminal could stay listed as a second interactive session under the conversation's name, and a session that had messaged the conversation before the move kept delivering to that terminal. |
| v2.1.260 | When a [delete is refused over unpushed commits](#what-deleting-a-session-removes), the message names the worktree's branch and how many commits are unpushed, and deleting the session again discards the worktree and its commits. Before this release, the refusal said only `worktree has commits that are not pushed anywhere`, deleting again was refused the same way, and deleting the session required pushing the commits or removing the worktree by hand. |
| v2.1.257 | `←` [detaches from an attached session while the `/btw` overlay is open](#attach-to-a-session), even mid-answer, and the overlay reopens when you next attach. Before this release, `←` didn't detach while the overlay was open. |
| v2.1.257 | When you run [`claude --resume <session-id> --bg`](#from-your-shell), Claude Code continues that session under its own ID, or starts a copy under a new ID and prints a `note:` line explaining why. `--continue`, a bare `--resume`, and `--resume` with a name or path start a copy with the same note. Before this release, `--resume` with `--bg` always started a copy under a new ID and said nothing. |
| v2.1.257 | When you dispatch a session from an agent view you opened with `←`, Claude Code starts it in [the permission mode the target directory configures](#permission-mode) through `permissions.defaultMode`. When the directory doesn't set one, the permission mode of the session you came from applies. Before this release, the dispatched session always started in the permission mode of the session you came from, overriding it. |
| v2.1.257 | `Ctrl+S`, `Ctrl+T`, and `Ctrl+G` in agent view [follow your `keybindings.json`](#keyboard-shortcuts): `Ctrl+S` and `Ctrl+T` through the `Agents` context's `agents:switchView` and `agents:togglePin` actions, and `Ctrl+G` through the `Chat` context's `chat:externalEditor` binding. Before this release, agent view ignored `keybindings.json` and these keys were fixed. |
| v2.1.257 | Starting the [background service](#the-supervisor-process) recovers from two failure causes. On a macOS npm installation, a start during a self-update [waits for the install](/docs/en/errors#eacces-when-starting-a-background-session) instead of running the placeholder that npm lays down while replacing the binary. On Windows, a stale `daemon.lock` written before the machine last booted, or whose recorded process ID now belongs to a different process, is replaced. Before this release, the macOS start failed with `Error: claude native binary not installed.` during the install window, and the Windows lock made every start fail with [`exited before it became reachable`](/docs/en/errors#background-service-exited-before-it-became-reachable) until you deleted `~/.claude/daemon.lock`. |
| v2.1.257 | When you open or dispatch a background session while another Claude Code process is downloading an npm update, Claude Code [keeps waiting up to two minutes](/docs/en/errors#eacces-when-starting-a-background-session) while the install runs, then fails saying `Claude Code is being updated by npm on this machine`. Before this release, the wait stopped at ten seconds, so the open failed with `Couldn't start the background service` while the download was still running. |
| v2.1.257 | A background session holding a [cross-session message](/docs/en/cross-session-messaging#control-inbound-messages) for your approval shows `approve message from` on its `Needs input` row, with the sender's address and the name the sender claims. Before this release, the row moved to `Needs input` but kept its previous text, so nothing in `claude agents` named the waiting message or its sender. |
| v2.1.257 | A prompt stashed with `Ctrl+S` inside an opened background session [is kept with the session](#what-persists-across-restarts), so `Ctrl+S` restores it after the session's process is stopped and started again. Before this release, the stash lived only in the running process and was lost when the session went idle long enough for its process to stop, or when it was stopped and then reopened. |
| v2.1.251 | In a background session that hasn't [moved into a worktree](#how-file-edits-are-isolated), Claude and the subagents it spawns can edit files inside a linked git worktree. |
| v2.1.251 | Claude Code forwards a cloud provider gateway exported in the shell you dispatch from, such as `ANTHROPIC_VERTEX_BASE_URL` or `ANTHROPIC_BEDROCK_BASE_URL` with its auth-bypass flag, to [the session's worker](#llm-gateway) under the same conditions as `ANTHROPIC_BASE_URL`. Before this release, if you backgrounded or dispatched from a shell authenticated only through such a gateway, every request the session made failed, because the endpoint and flag were dropped from its environment. |
| v2.1.251 | When a background session starts while another Claude Code process is refreshing a [plugin marketplace](/docs/en/plugins/overview), such as a sibling session running the [marketplace auto-update](/docs/en/plugins/install#keep-plugins-updated), Claude Code keeps that marketplace's plugins available. Before this release, such a session could start without any of that marketplace's skills, agents, hooks, and MCP servers and stay that way for its whole run. |
| v2.1.248 | `Shift+Enter` in the [dispatch input](#keyboard-shortcuts) inserts a newline, matching the main prompt, and `Ctrl+Enter` dispatches and attaches immediately in terminals where the `?` overlay lists `ctrl+enter to start and open`. Before this release, `Shift+Enter` dispatched and attached. |
| v2.1.248 | [Deleting a session](#what-deleting-a-session-removes) succeeds when the worktree's commits are already on the local copy of your `origin` remote's default branch and your main checkout has that branch checked out; before this release, the delete was refused with `has commits that are not pushed anywhere`. |
| v2.1.248 | A session backgrounded with `←` or `/background` holds the [`git worktree lock`](/docs/en/worktrees#clean-up-subagent-and-background-session-worktrees) on its worktree while it runs; before this release, backgrounding released the lock, and cleanup or `git worktree remove` could remove the worktree under the running session. |
| v2.1.248 | A background session that wasn't waiting on your input and is found dead more than 48 hours after its last activity, such as after the machine was off for days, [shows as stopped](#sessions-show-as-failed-after-shutdown) with `ended while the background service was off`, and `Enter` on it asks before resuming its saved conversation. Before this release, such a session reappeared as a fresh failure sorted to the top of the list, and a single `Enter` pulled the weeks-old conversation into the foreground. |
| v2.1.248 | Opening a stopped row whose conversation [you resumed in another terminal](#opening-a-session-says-the-conversation-is-already-open) is refused with `Can't open — this session is running in another terminal`, and the row shows `Open in a terminal` instead of showing under `Working`. Before this release, opening the row started a second process writing to the same conversation. |
| v2.1.248 | A background session waiting on a permission decision while a `PermissionRequest` or `PreToolUse` hook printed an invalid answer [names the hook event and the schema error on its row](#peek-and-reply). Before this release, the row showed only the pending request. |
| v2.1.248 | On Windows, `claude agents` responds to the keyboard when launched in a terminal tab that an earlier program left in win32-input-mode. Before this release, Claude Code didn't decode the key records such a tab sends. |
| v2.1.247 | On Linux and WSL, a session [whose terminal host process died](#the-terminal-host-died-or-the-session-stopped-responding) fails within seconds with the reason. An open that produces no output ends after about ten seconds with a restart offer, and `Enter` on the row restarts the session with its conversation; `claude attach <id>` reports the cause and exits. Before this release, opening such a session showed `opening… · esc to cancel` indefinitely and `claude attach <id>` waited without reporting an error. |
| v2.1.246 | On an npm installation, when the [background service](#the-supervisor-process) fails to start while `npm install -g @anthropic-ai/claude-code` is replacing the binary, Claude Code waits up to ten seconds for the install to finish and retries before reporting [`EACCES: permission denied`](/docs/en/errors#eacces-when-starting-a-background-session). |
| v2.1.246 | When the [background service](#the-supervisor-process) process dies after printing an error, Claude Code reports the failure and [quotes the service's first error line](/docs/en/errors#background-service-exited-before-it-became-reachable). |
| v2.1.246 | If your machine sleeps while the [background service](#the-supervisor-process) is starting, Claude Code retries the start once instead of failing. |
| v2.1.246 | Claude Code waits about two minutes instead of 45 seconds for a newly started [background service](#the-supervisor-process) that is alive but slow to accept connections. |
| v2.1.246 | The [background service](#the-supervisor-process) starts from your home directory, so on macOS and Linux a starting directory that was deleted or moved no longer blocks the start. |
| v2.1.246 | `/fork` [copies the full conversation](#copy-the-session-with-%2Ffork) from a session that itself started as a copy and hasn't recorded a new prompt since: a `/fork` copy you attached to, a session reattached after `←` or `/background` moved it to the background, or a session started with `claude --resume <id> --fork-session`. Before this release, if you ran `/fork` in such a session before sending it a new prompt, Claude Code printed the normal confirmation but started the copy with an empty conversation. Moving such a session to the background with `←` or `/background` lost the conversation the same way. |
| v2.1.246 | When you open a session you just dispatched while its worker process is still starting, such as by pressing `Enter` on its row, Claude Code waits for the process and then attaches. Before this release, if you pressed `Enter` while the process was still starting, Claude Code could stop the session with [`Session <id> was stopped while the respawn was in flight`](/docs/en/errors#session-was-stopped-while-the-respawn-was-in-flight). |
| v2.1.246 | When you [background](#from-inside-a-session) a named session, Claude Code lists it once. Before this release, the terminal you pressed `←` in could appear in `claude agents --json` as a second session under the same name. |
| v2.1.246 | When you [background](#from-inside-a-session) a named conversation again, Claude Code can number the new row's name, such as `my-session (2)`, with the existing row keeping its name. Before this release, Claude Code added another row under the identical name. |
| v2.1.239 | With [vim editor mode](/docs/en/interactive-mode#vim-editor-mode) on, pressing `Esc` in agent view's input switches from INSERT to NORMAL mode and keeps your text, matching the main prompt. Before this release, `Esc` cleared the input. |
| v2.1.233 | For a session linked to a GitLab merge request, Claude Code writes the row's label in GitLab's `!1234` reference syntax. You can also paste the merge request's URL into the [dispatch input](#filter-sessions) to select that session. Before this release, the label rendered as `#1234`, and a pasted merge request URL matched a session only when its first prompt contained the URL. |
| v2.1.227 | [Deleting a session](#what-deleting-a-session-removes) keeps the session and its worktree while another live Claude Code session is running inside that worktree directory. Agent view shows `not deleted` on the row and the reason in the footer, and `claude rm` prints `kept <id>` with the reason, which names the other session's process ID. Before this release, deleting the session removed the worktree while the other session was still working in it. |
| v2.1.225 | `claude agents` in a directory you haven't trusted shows the same [workspace trust dialog](/docs/en/permissions#project-allow-rules-and-workspace-trust) that `claude` shows on startup, before agent view opens. Accepting saves trust for that workspace; declining exits without opening agent view. Before this release, `claude agents` opened without asking, so sessions you dispatched from it ran in a directory you'd never been asked to trust. With the list grouped by directory, hovering the mouse over a row highlights it without changing the [dispatch target](#dispatch-to-a-specific-directory); selecting a row with the arrow keys or a click still changes the target. Before this release, moving the mouse over a session in another project silently changed the directory the next dispatched session started in. |
| v2.1.221 | `/status` shows a `Session kind` row: `background job · attached` or `background job · unattended` in a background session, depending on whether a terminal is attached, and `interactive` in any other session. Before this release, `/status` didn't report the session kind. `/fork`: Claude Code instructs [the copy](#from-inside-a-session) to isolate its work from the original session's: the copy creates a worktree of its own before making code changes, stays out of the original session's worktree, and bases a new branch on the original's branch when its task builds on that work. See the linked section for the exact conditions. Before this release, the copy received no isolation instruction and could end up editing the worktree or checkout the original session was still working in. With [vim editor mode](/docs/en/interactive-mode#vim-editor-mode) on, pressing `←` right after undoing the prompt back to empty with `u` asks for the same confirmation as deleting the text or moving through prompt history, and switches only on the second press; before this release the press switched immediately. |
| v2.1.219 | With [vim editor mode](/docs/en/interactive-mode#vim-editor-mode) on, pressing `←` on an empty prompt opens agent view from NORMAL mode as well as INSERT, and the footer's `←` hint shows in NORMAL mode; before this release the gesture and hint were INSERT-only, and in NORMAL mode `←` on an empty prompt did nothing. Typing into the input while Claude Code waits to background the session cancels the switch with `Backgrounding cancelled — you have unsent text in the input. Send it or clear it, then press ← again.` so a typed draft isn't lost. |
| v2.1.218 | Pressing `←` within two seconds of a deletion that emptied the prompt, or of moving through prompt history, shows `Press ← again to open agents`, or `Press ← again to go back to agents` in an attached session, and switches only on a second press at least a second later; before this release the press switched immediately. A `←` that arrives inside pasted or scripted input no longer triggers the switch. Backgrounding a foreground session with `←` shows `Your conversation moved to the background` above the list, and `Esc` at the root of agent view returns to that conversation instead of exiting to the shell, with double `Ctrl+C` remaining the exit; if the conversation can't be reopened, Claude Code exits and prints a `claude --resume` command for it. On Windows, a `←` pressed within about half a second of attaching shows `Ambiguous ←, press again to detach` and detaches on the second press. |
| v2.1.217 | The pull request badge on a session's row renders as a hyperlink even when Claude Code can't detect terminal hyperlink support, for example over SSH or tmux; set [`FORCE_HYPERLINK=0`](/docs/en/env-vars) to render it as plain text. Before this release, the badge rendered as plain text when support wasn't detected. |
| v2.1.216 | `/fork`: the [confirmation](#from-inside-a-session) is one line, showing the copy's state, the name of its agent-view row, and its session ID for `claude attach`, ending with `runs in the origin tree` or `edits this checkout` only when the copy runs in the main working tree or edits the checkout you have open. Clicking the name backgrounds this session and opens agent view in the copy's session. The confirmation no longer restates the copy's inherited permission mode; earlier versions printed a multi-line confirmation with no clickable name. Needs input: `/install-github-app` and the `/mcp` settings list, run while nobody is attached, show the session under `Needs input` with a row naming the command, and attaching and re-running the command continues; from v2.1.208 through v2.1.215 they were refused outright in that state. `--agent` restore: resuming or restarting a [backgrounded `--agent` session](#from-your-shell) restores the agent's system prompt and tool restrictions, searching the session's own directory for the agent first, when its workspace is trusted; a session whose agent no longer exists continues with the default tools and system prompt and opens with a visible warning, instead of silently reverting to the default agent. `Ctrl+X`: pressing it twice deletes a session even when the stop attempt fails, instead of a failed stop cancelling the pending delete, and a deleted session whose worker process had died no longer reappears on the next refresh. Worktree deletion: a session whose worktree directory belongs to no git repository can be deleted; before this release every attempt to delete such a session was refused. A directory that's already gone clears immediately. The agent view double-press removes a directory that still has files, running your `WorktreeRemove` hook for a hook-created directory, unless another session's records also name it. `claude rm` keeps such a directory whenever files remain. |
| v2.1.214 | A session backgrounded with `←` or `/background` and left idle with nothing running has its process stopped like any other idle session, instead of keeping its process and the background service running indefinitely. A completed session can be removed with `claude rm` or from agent view after the background service has gone idle, and a session that entered a worktree after being dispatched from a directory that isn't a git repository, such as a multi-repo workspace folder, can be deleted from agent view when the worktree itself belongs to a git repository, because the cleanup is resolved from the worktree instead of the directory the session was dispatched from; both removals were refused on every attempt before. Reopening a stopped session restores its saved conversation even when a folder in the transcript store can't be read. |
| v2.1.213 | `/install-github-app`, the [`/mcp`](/docs/en/mcp) settings list, and MCP authentication actions work in a background session while a terminal is attached, and are refused only when nobody is attached, with a message telling you to attach and run the command again; from v2.1.208 through v2.1.212 they were refused even with a terminal attached. |
| v2.1.212 | [`/fork` in an interactive session](#from-inside-a-session) copies the conversation into a new background session while the original keeps running; the earlier forked-subagent behavior of `/fork` moved to `/subtask`. With [agent view turned off](#turn-off-agent-view), `/fork` keeps the forked-subagent behavior. |
| v2.1.212 | [Typing a bare `/resume` in agent view](#bring-back-a-past-session) opens a picker of past sessions of the repository you opened agent view from. |
| v2.1.211 | Waking a stopped session by attaching or replying from the directory it runs in forwards your shell's gateway `ANTHROPIC_BASE_URL` again, under the same conditions as a fresh dispatch, so a session authenticated through a gateway `ANTHROPIC_AUTH_TOKEN` resumes on the gateway instead of reporting `Not logged in`. Attaching to a stopped session that was backgrounded from another conversation before its first response finished is refused with `This session has no saved transcript` instead of silently starting a blank conversation under the same session id; opening the same row from agent view showed the refusal in the footer. Ending the process of a `←` or `/background` session from outside Claude Code marks it stopped instead of the supervisor restarting it, a stop already recorded on disk is honored unless a reply you sent is still waiting to be delivered, a session restarted after a crash is told it was restarted, and a restarted `←` or `/background` session doesn't resume an interrupted response older than about an hour. A session-naming reply that answers or refuses the prompt instead of labeling it, such as for a prompt that's mostly a link, is discarded and the row keeps a name taken from the prompt text. Deleting a session whose worktree git no longer recognizes succeeds, leaving the worktree directory on disk and naming its path, instead of every attempt being refused. A refused delete shows the reason on the session's row, including the underlying git error when the worktree couldn't be removed, instead of the row silently reappearing. |
| v2.1.210 | `claude attach` waits while the background service is starting or reconnecting instead of failing with a `job not found` or `still starting` error, reports a session that finished during the attach as exited, and applies a terminal resize made during a slow attach when the attach completes. The prompt footer's `←` needs-input count appears on every provider, including third-party providers that previously showed the plain `← for agents` form. Backgrounding a session with `←` carries Claude's task list to the background session instead of dropping it. The row you pressed `←` from keeps a bold, undimmed name after the selection moves. `claude agents --effort` accepts `ultracode` instead of silently dropping it. |
| v2.1.208 | Attaching to a session whose process has stopped shows the last screenful of its transcript while the process starts, instead of only a `Session is starting` note. A reply that can't be delivered because the background service is unreachable or the send fails is saved and sent as the session's next prompt when its process starts again; before this release, a reply lost while the background service was unreachable was discarded. A process whose own binary was replaced by an update can still start the supervisor, from the installed `claude` launcher or the newest version on disk, instead of failing until Claude Code was restarted. A supervisor running an older version never restarts an idle session started by a newer version onto its own older binary. Deleting a session removes its worktree even after the session moved the worktree onto a different branch, and keeps the worktree together with the session row when the worktree has commits that aren't pushed anywhere or another session claims it, instead of destroying the commits or orphaning the worktree. `/install-github-app` and the `/mcp` settings list and its authentication actions are refused in a background session with a message naming the alternative; in v2.1.208 only, the `/model` picker was refused the same way and a typed `/model <name>` switched that session only instead of also saving your default model. |
| v2.1.207 | The peek panel opens with the sentence the row truncates, such as the exact question for a session that's waiting on you, and shows how long a blocked session has been waiting as a single `waiting 3m` line instead of prefixing the same timestamp to the status sentence and the question. Pasting the same text again in the dispatch input expands the collapsed `[Pasted text #N]` placeholder instead of adding a second one. A background session named by accepting a plan shows that name on its row. A background session that moved into a worktree keeps its conversation when its process is restarted from agent view. |
| v2.1.206 | Row summaries fill the row's remaining width and truncate only at the terminal's right edge instead of at 64 columns. After the supervisor restarts into a new Claude Code version, it restarts the remaining idle background sessions onto that version in the background instead of a few per minute. Deleting a session with `Ctrl+X` or `claude rm` also clears it from the supervisor's session list, so the row no longer reappears after a supervisor restart. A `CLAUDE_CODE_EXTRA_BODY` request-body override exported in the dispatching shell reaches background sessions instead of being ignored. |
| v2.1.205 | The prompt footer's `←` hint in a regular `claude` session counts the background agents waiting on you, such as `← 2 agents`. Row summaries show the session's own one-line report, truncated at 64 columns, instead of a raw tool invocation or a `done/total` count; directory-grouped rows open with a colored state word. The peek panel opens with the full status sentence and, for a session waiting on you, its exact question above the reply input. Sessions that edit, comment on, close, or mark a pull request ready with `gh` are linked to it, not only ones that create or check out a pull request, a push links a pull request even when the local branch name doesn't match, and a pull request whose creating command's output exceeded the inline limit is linked too. A turn with no readable text keeps the session's previous state instead of flipping it back to `Working`. `claude attach` waits up to about 60 seconds for a session that's restarting, with a status line naming why, instead of failing. |
| v2.1.203 | A gateway `ANTHROPIC_BASE_URL` exported in the dispatching shell reaches the sessions dispatched from it into that same directory when the supervisor shares that gateway environment, instead of being dropped while the API key exported alongside it was kept. The dispatching shell's `PATH` is applied to each session's worker. Pressing `←` while subagents are running waits for them instead of restarting them after ten seconds. The empty list always shows the section headers with a description under each. Typing `@` in the dispatch input also lists the launch repository's registered git worktrees that live inside its directory tree. An effort inherited from the `effortLevel` setting follows later edits to that setting instead of being fixed at dispatch. Opening a stopped session whose conversation is already open in another running session is refused with a message instead of failing the row. A command that isn't available in agent view leaves the typed text in the input. A `WorktreeCreate` hook that fails outside a git repository no longer blocks the session from editing files. |
| v2.1.202 | A name set with `/rename` or `Ctrl+R` on a background session persists when the supervisor stops and restarts its process, instead of reverting to the name the session was dispatched with. |
| v2.1.200 | An older Claude Code version that rewrites the session list in `roster.json` preserves fields written by a newer version, matching the existing `state.json` guarantee, so sessions started by the newer version keep accepting input after the supervisor restarts. When you open a session that has stopped responding, the supervisor restarts its process and the session continues the interrupted response from where it left off. Agent view applies a `--plugin-dir` flag placed after `agents` to its own subagent and skill autocomplete in the dispatch input as well as dispatched sessions. |
| v2.1.199 | A background session whose process exits before it finishes starting on a low-memory host shows `possibly low memory — free some up and retry` in its row status instead of only the bare exit reason. Backgrounding a session with `←` or `/background` carries its `/color` over to the new row. |
| v2.1.198 | Agent view sends a notification through `preferredNotifChannel` when a background session needs input, finishes, or fails, and fires the `Notification` hook with the `agent_needs_input` or `agent_completed` type. `←` and `/exit` inside `claude attach <id>` return to agent view instead of exiting to the shell; `Ctrl+Z` returns to the shell. |
| v2.1.198 | A background session that isolated its work in a worktree commits, pushes its own isolated branch, never `main` or `master`, and opens a draft pull request when it finishes instead of asking first. |
| v2.1.198 | `/login` runs in agent view and opens the sign-in dialog. The `Background work is running` exit dialog offers `Move to background and exit`. The exit handoff also covers background subagents, which resume from their transcript on the next wake instead of being reported as failed. `claude --bg` combined with `-p` or `--print` is rejected with an error. |
| v2.1.196 | A single `←` press backgrounds a foreground session; earlier versions required two presses, with a footer hint and a confirm. `--dangerously-skip-permissions` passed to `claude agents` shows the bypass disclaimer instead of being silently dropped. Interactive sessions you never named carry a default name such as `my-app-3f` in session listings and `claude agents --json`. Background shell commands survive the session's process being stopped, restarted, or updated, including on Windows; set `CLAUDE_CODE_DISABLE_BG_EXIT_HANDOFF=1` to turn the handoff off. A transcript misread as empty on restart is renamed with an `.orphaned-` suffix instead of deleted. |
| v2.1.195 | In-flight background work carries over when you background a session on Windows too. The `Completed` group fills the remaining vertical space and the header compacts on short terminals. An older Claude Code version no longer drops newer sessions' `state.json` fields or hides those sessions from `claude agents`. Attaching to a stopped session switches immediately instead of showing a blank screen for up to five seconds. A supervisor that can't accept connections exits and releases its lock on its own. |
| v2.1.191 | `claude --bg` with an `--agent` name that doesn't match any of your subagents fails the launch: the session exits immediately with an `--agent '<name>' not found` error instead of running with the default agent. |
| v2.1.174 | Background sessions no longer inherit gateway endpoint variables such as `ANTHROPIC_BASE_URL` from the supervisor's launch shell; the supervisor supplies a fresh credential snapshot to pre-warmed workers, fixing spurious `Could not resolve authentication method` errors. |
| v2.1.172 | `/model` in the dispatch input sets a session-scoped dispatch model override. |
| v2.1.161 | Row summaries show a `done/total` count for parallel work items; the peek panel names the longest-running parallel work item. |
| v2.1.157 | `claude agents` accepts `--agent`; dispatched sessions honor the `agent` setting. |
| v2.1.145 | Voice dictation supported in the peek-panel reply input and the dispatch input. |
| v2.1.143 | `worktree.bgIsolation` setting added; `claude agents` accepts `--allow-dangerously-skip-permissions`. |
| v2.1.142 | `claude agents` accepts `--permission-mode`, `--model`, `--effort`, `--dangerously-skip-permissions`, `--settings`, `--add-dir`, `--plugin-dir`, `--mcp-config`, and `--strict-mcp-config`. |
| v2.1.141 | `claude agents` accepts `--cwd` to scope the list to one project. |
| v2.1.139 | Agent view introduced as a research preview. |