# Run agents in parallel
Source: https://code.claude.com/docs/en/agents

Compare the ways Claude Code can take on multiple tasks at once: subagents, agent view, agent teams, dynamic workflows, and projects.

Claude Code has five ways to work on several tasks at once: [subagents](/docs/en/sub-agents), [agent view](/docs/en/agent-view), [agent teams](/docs/en/agent-teams), [dynamic workflows](/docs/en/workflows), and [projects](/docs/en/claude-projects). They differ in how involved you stay, from steering each conversation yourself to letting Claude coordinate a group of workers, and in whether the work runs on your machine or in the cloud.

| Approach | What it gives you | Use it when |
| :- | :- | :- |
| [Subagents](/docs/en/sub-agents) | Delegated workers inside one session that do a side task in their own context and return a summary | A side task would flood your main conversation with search results, logs, or file contents you won't reference again |
| [Agent view](/docs/en/agent-view) | One screen to dispatch and monitor sessions running in the background, opened with `claude agents`. Research preview | You have several independent tasks and want to hand them off, check status at a glance, and step in only when one needs you |
| [Agent teams](/docs/en/agent-teams) | Multiple coordinated sessions with a shared task list and inter-agent messaging, managed by a lead. Experimental and disabled by default | You want Claude to split a project into pieces, assign them, and keep the workers in sync |
| [Projects](/docs/en/claude-projects) | One ongoing conversation at claude.ai/code or in the desktop app. Claude starts parallel sessions called threads, gives each one the project's instructions, and shows you which ones need you. Threads run in the cloud, or on your computer through Remote Control when you ask. Public beta on Pro, Max, Ultra, Team, and Enterprise | The work spans many tasks over days or weeks, should keep running when your machine is off, and you'd rather describe it once than dispatch and track each session |
| [Dynamic workflows](/docs/en/workflows) | A script that runs many subagents and cross-checks their results, for work too big to coordinate one turn at a time or that needs more than a single pass | A job outgrows a handful of subagents, or you want findings verified against each other: a codebase-wide audit, a 500-file migration, cross-checked research, or a plan drafted from several angles |

In every approach the workers are Claude sessions. To involve a different tool, expose it to Claude as an [MCP server](/docs/en/mcp).

Three more tools support this work without being a way to run agents themselves:

* [Worktrees](/docs/en/worktrees) give each session a separate git checkout, so parallel sessions each edit their own copy of the files. Use them for sessions you run yourself. A session you dispatch from agent view [moves into a worktree of its own before it edits files](/docs/en/agent-view#how-file-edits-are-isolated), and subagents you spawn can each get one too.
* [Cross-session messaging](/docs/en/cross-session-messaging) lets Claude list and message your other Claude Code sessions on this machine, on another machine, or [in the cloud](/docs/en/claude-code-on-the-web), so sessions you run yourself can pass findings and status between themselves.
* [`/batch`](/docs/en/commands) is a [skill](/docs/en/skills) that has Claude split one large change into 5 to 30 worktree-isolated subagents. It's a packaged use of subagents and worktrees, not a separate coordination style.

A few other features run Claude without you driving each step, but they solve a different problem than splitting work across agents:

* A [background bash command](/docs/en/interactive-mode#background-bash-commands) runs one shell command without blocking the conversation. It doesn't spawn an agent.
* A [forked subagent](/docs/en/sub-agents#fork-the-current-conversation) is a subagent that inherits your full conversation context instead of starting fresh. It's a way to spawn a subagent, not a separate surface. Start one with `/subtask`. Claude also spawns one itself where [fork mode](/docs/en/sub-agents#turn-fork-mode-on-or-off) is on. To copy the whole session into a new [background session](/docs/en/agent-view#from-inside-a-session) that runs alongside it, use `/fork`. With [agent view turned off](/docs/en/agent-view#turn-off-agent-view), the forked-subagent command is `/fork` instead and `/subtask` isn't available.
* A [cloud scheduled task](/docs/en/routines) runs a session on a schedule in the cloud, not in parallel on your machine.

> [!NOTE]
>
> Running several sessions or subagents at once multiplies token usage. See [Costs](/docs/en/costs) for usage and rate limit details.

## Choose an approach

The right approach depends on who coordinates the work, whether the workers need to communicate, and whether they edit the same files:

* **Who coordinates the work?**
  * Claude delegates and collects results inside one conversation: [subagents](/docs/en/sub-agents)
  * You hand off independent tasks and check back later: [agent view](/docs/en/agent-view)
  * Claude plans, assigns, and supervises a group of workers: [agent teams](/docs/en/agent-teams), experimental and disabled by default
  * A script holds the plan instead of Claude's turn-by-turn judgment: [dynamic workflows](/docs/en/workflows). See [how workflows compare to subagents and skills](/docs/en/workflows#when-to-use-a-workflow)
* **Do the workers need to talk to each other?** Claude can pass findings with [cross-session messaging](/docs/en/cross-session-messaging) between sessions you run yourself, including the sessions you dispatch from agent view. Subagents report results back to the conversation that spawned them, and agent view sessions report results only to you. Teammates in an agent team message each other directly and, when they [have the Task tools](/docs/en/tools-reference#task-tool-availability), share a task list.
* **Do the tasks touch the same files?** Isolate the work with [worktrees](/docs/en/worktrees). Subagents and sessions you run yourself can each use a separate worktree. Agent teams don't isolate teammates in worktrees, so [partition the work](/docs/en/agent-teams#avoid-file-conflicts) so each teammate owns a different set of files.

## Check on running work

The command for checking on running work depends on which approach you used:

* For background sessions, `claude agents` opens [agent view](/docs/en/agent-view): one screen showing every session, its state, and which ones need your input.
* For a [named](/docs/en/sub-agents#subagent-names) background subagent in the current session, type `@` and the first letter of its name to see its status. To [create and edit custom subagents](/docs/en/sub-agents#configure-subagents), ask Claude or edit the files in `.claude/agents/` or `~/.claude/agents/`.
* For anything running in the background of the current session, `/tasks` lists each item and lets you check on, attach to, or stop it. The list also includes subagents that have finished.
* For dynamic workflows, `/workflows` lists running and completed runs, the phase each is in, and how many agents have finished.

For a desktop view of all your sessions, see [parallel sessions in the desktop app](/docs/en/desktop#work-in-parallel-with-sessions).

## Learn more

Each guide below covers setup and configuration for one approach:

* [Create custom subagents](/docs/en/sub-agents): define reusable specialists and control which tools they can use.
* [Manage agents with agent view](/docs/en/agent-view): dispatch sessions, watch their state, and attach when one needs you.
* [Orchestrate agent teams](/docs/en/agent-teams): set up a lead and teammates, assign tasks, and review their work.
* [Orchestrate dynamic workflows](/docs/en/workflows): run a bundled workflow or have Claude write one that runs many subagents and verifies their findings against each other.
* [Run parallel sessions with worktrees](/docs/en/worktrees): start Claude in an isolated checkout, control what gets copied in, and clean up afterward.