# Claude Approvals
Source: https://code.claude.com/docs/en/approvals

Set how many people a path in your GitHub repository needs, and where Claude may approve, with a policy file and a pull request check

Claude Approvals is a check on GitHub pull requests that reports who still has to approve. It follows a [policy](/docs/en/approvals-policy), a file in your repository that can set how many people have to approve a change to a path and where Claude may approve.

> [!TIP]
>
> To turn on Claude Approvals in a repository, follow [Set up Claude Approvals](/docs/en/approvals-setup).

To evaluate a pull request, Approvals reads the policy, finds the rules that apply, and counts approvals:

![Diagram of how Claude Approvals evaluates a pull request. Approvals reads the policy on the default branch, finds the rules that apply and takes the strictest, and counts approvals. A check and a comment appear on the pull request. If the policy allows, an approving review appears too.](https://mintcdn.com/claude-code/gL7ZNMqlDOLl_1GR/images/approvals-flow.svg?fit=max\&auto=format\&n=gL7ZNMqlDOLl_1GR\&q=85\&s=9055354de5c1cb55a80d9b17dd717d8c)

Use Approvals to set how many people have to approve a change, with more on risky changes and fewer on routine ones. For example, you can require two people for billing code, and one person for test fixtures once [Code Review](/docs/en/code-review) passes.

> [!NOTE]
>
> For permission prompts in a Claude Code session, see [Configure permissions](/docs/en/permissions).

## Find Claude Approvals on a pull request

Approvals adds a check named **Claude Approvals** to the pull requests that it evaluates. The check's title says what's still needed, such as **Waiting on human review from any person (1/2)**. A title that starts with **(observe mode)** means that the policy wasn't enforced when the check ran. In [observe mode](#set-up-claude-approvals), the check shows what your policy would decide.

Claude also posts a comment with the reasons.

Your policy can let Claude post an approving review too:

* **In github.com repositories where the Claude GitHub App reports the check**: that review comes from `claude[bot]`
* **On a pull request that `claude[bot]` opened**: that review comes from `claude-approvals[bot]`, once you add the [Claude Approvals GitHub App](/docs/en/approvals-pull-requests#pull-requests-that-claude-opens)

For the common titles and what to do about each, see [Find your approval status and what to do next](/docs/en/approvals-pull-requests#find-your-approval-status-and-what-to-do-next). If a pull request has no check, see [No Claude Approvals check appeared](/docs/en/approvals-troubleshooting#no-claude-approvals-check-appeared).

## Example policy

You write a policy as a list of rules in `.claude/approvals.yml`.

This policy has one rule, which asks for two people on every change:

```yaml theme={null}
# .claude/approvals.yml
version: 1
mode: observe
rules:
  - purpose: "A change takes two people, and Claude doesn't approve."
    paths: ["**"]
    verdict: { claude: comments, seats: 2 }
    advisory: [claude/code_review]
```

Each part of the policy sets one thing:

* **`mode: observe`**: starts the policy in [observe mode](#set-up-claude-approvals)
* **`purpose`**: says why the rule exists
* **`paths`**: names the files that the rule matches, which here is every file
* **`seats: 2`**: asks for two people, one of whom [can be the author](/docs/en/approvals-policy#whether-a-pull-request’s-author-counts)
* **`claude: comments`**: means that Claude doesn't approve
* **`advisory`**: [keeps automatic Code Reviews](#keep-automatic-code-reviews)

You can also give a rule a condition, which can read facts about the pull request and classifiers' answers:

* **[Facts](/docs/en/approvals-policy#if) about the pull request**: such as how many lines changed, who opened it, and which branch it targets
* **A [classifier's](/docs/en/approvals-classifiers) answer**: a model's judgment on a question such as how risky the change is

A condition can't read CI results, so keep CI as its own required check in GitHub.

## Before you turn on Approvals

Before you add a policy file to a repository, check that your organization qualifies and who can turn Approvals on or off. Then see what Approvals changes for merges, Code Review, and billing.

### Availability

Approvals is in public beta for Claude organizations on [Team and Enterprise](/docs/en/feature-availability#features-that-require-a-claude-subscription) plans, as part of [Claude Ship](/docs/en/claude-ship). It works on github.com, including GitHub Enterprise Cloud. Compliance settings limit who can use it:

* **Not available**: with [Zero Data Retention](/docs/en/zero-data-retention) enabled, the [HIPAA configuration](/docs/en/hipaa-setup) applied, or customer-managed encryption keys (CMEK)
* **Can't start Approvals**: with FERPA or Access Transparency settings

### Who can turn Approvals on or off

Once the [prerequisites](/docs/en/approvals-setup#prerequisites) are met, anyone who can merge a policy file into the default branch can turn Approvals on. An Owner or [Claude Ship admin](/docs/en/claude-ship#delegate-claude-ship-administration) of the Claude organization can [turn Approvals off](/docs/en/approvals-setup#turn-off-approvals) for the whole organization, and it then stays off when a policy file merges.

### Merges without human review

A pull request can merge without human review when your policy or your GitHub rules allow it, for example:

* **You leave the check optional**: for the **Claude Approvals** check to block a merge, make it a required check in GitHub and enforce the policy
* **You set the [`seats`](/docs/en/approvals-policy#verdict) field to `1` or `0`**: with `seats: 1`, the author can meet it alone. With `seats: 0`, a pull request can merge without any human review, whether a person or a bot wrote it. To require approval from a person other than the authors, [add a policy rule that excludes authors](/docs/en/approvals-github-rules#ask-for-a-person-who-isn’t-an-author)
* **GitHub counts Claude's approval**: if you require one approval in a GitHub branch rule, Claude's approving review can be that approval. To stop Approvals from posting that review, add an unconditional `claude: comments` rule to an enforced [root policy file](/docs/en/approvals-policy#where-to-put-a-policy-file). Write it for every path and set `nested: inherit` on it, as in [the rule that excludes authors](/docs/en/approvals-github-rules#ask-for-a-person-who-isn’t-an-author). A parent policy file can bypass that rule with [`nested: bypass`](/docs/en/approvals-policy#rule-keys)
* **You set `claude: approves` on a rule**: Claude can approve an unreviewed change. To get a review first, [let Claude approve only when Code Review passes](/docs/en/approvals-setup#let-claude-approve-when-code-review-passes)

For the other cases, see [Merges without human review](/docs/en/approvals-github-rules#merges-without-human-review).

### Keep automatic Code Reviews

[Code Review](/docs/en/code-review), another Claude Ship agent, can review each pull request automatically. Automatic reviews normally stop on a pull request whose changed files are each under a directory with a policy file, unless a rule for those files names the `claude/code_review` classifier. This applies to enforced policies and in [observe mode](#set-up-claude-approvals).

To keep automatic reviews, [list `claude/code_review` in a rule](/docs/en/approvals-policy#advisory), as the [example policy](#example-policy) does under `advisory`.

### Billing for Approvals

Approvals bills your organization's [usage credits](https://support.claude.com/en/articles/12429409-extra-usage-for-paid-claude-plans), by tokens, for the Code Reviews and classifier runs that a policy starts. See [what starts a charge](/docs/en/approvals-setup#what-approvals-costs).

## Set up Claude Approvals

To set up Approvals, start your policy in observe mode, where the **Claude Approvals** check shows what your policy would decide. Reviews and classifier runs are billed in observe mode. For starter policies and the steps, see [Set up Claude Approvals](/docs/en/approvals-setup).

## Related resources

* [Work with Claude Approvals on a pull request](/docs/en/approvals-pull-requests): check titles and comment commands
* [Approvals and your GitHub rules](/docs/en/approvals-github-rules): required reviews, CODEOWNERS, and merge queues
* [Policy file reference](/docs/en/approvals-policy): keys and an example policy
* [Troubleshoot Claude Approvals](/docs/en/approvals-troubleshooting): when no check appears or a policy file is refused
* [Configure permissions](/docs/en/permissions): permission prompts in Claude Code