# Claude Approvals classifiers
Source: https://code.claude.com/docs/en/approvals-classifiers

Let a Claude Approvals rule depend on Code Review's answer or on a question you define. Add a classifier, read its answer, and limit what a run costs.

In [Claude Approvals](/docs/en/approvals), you decide who has to approve a pull request by writing rules in your [policy file](/docs/en/approvals-policy). A classifier answers a question about the change, such as whether Code Review passed or how risky the change is, and you can make a rule depend on its answer. For example, you can require two people, or only one when a classifier rates the change as low risk.

A rule can decide from paths, facts, and classifiers:

* **Paths**: which files the pull request changes
* **[Facts](/docs/en/approvals-policy#if)**: details of the pull request itself, such as how many lines changed or who opened it
* **Classifiers**: the answer to a question about the change. Use one for what paths and facts can't express

Claude Approvals is in [public beta](/docs/en/approvals#availability) for organizations on Team and Enterprise plans.

## How a classifier works

A classifier has a name, a question, and the answers that it can give. Its answer reaches a rule in these steps:

1. **Choose or define a classifier**: `claude/code_review` and `claude/diff` [come with Claude Approvals](#classifiers-anthropic-provides). A custom classifier is a folder in your repository, `.claude/classifiers/<name>/`, on the default branch
2. **Name it in a rule**: write the classifier's name in a rule's condition in your policy file, `.claude/approvals.yml`. For a custom classifier in the folder `change_risk`, the name is `repo/change_risk`, as in `"repo/change_risk = low"`
3. **Approvals runs it on a pull request**: for example, when a pull request opens ready for review and changes a file that the rule matches. See [When a classifier runs](#when-a-classifier-runs). Each run that calls a model is [billed](#what-a-classifier-run-costs) to your organization's usage credits
4. **The rule uses the answer**: the answer helps decide who has to approve. It shows under **Classifier results** in Claude's comment on the pull request, unless a [`reuse`](/docs/en/approvals-policy#reuse) condition reads it

## Example classifier definition

You define a custom classifier in a file named `def.yml`. The file holds the question for the model, in `prompt`, and the answers that the model can pick, in `outputs`.

This example defines a classifier named `change_risk`. Its `prompt` asks the model to rate how risky a change is, and its `outputs` lets the model answer `low`, `medium`, or `high`:

```yaml theme={null}
# .claude/classifiers/change_risk/def.yml
version: 1
description: "How risky is this change to ship?"
model: opus
prompt: |
  Rate how risky this change is to ship.
  high: it touches sign-in, billing or a data migration.
  medium: it changes behavior a user can see.
  low: anything else.
  When two ratings fit, pick the higher.
outputs:
  risk: { type: ordinal, values: [low, medium, high] }
```

Each key in the example does one job:

| Key | In this example |
| :- | :- |
| `version` | The format's version, `1` |
| `description` | One line that says what the classifier asks |
| `model` | The Claude model that answers, here an Opus model |
| `prompt` | The question. It says what each rating means, and which one to pick when two fit |
| `outputs` | The answers that the model picks from. This classifier has one output, `risk`, and its `values` run from least to most |

A definition can also set `inputs`, `tools`, and `budget`. See [Classifier definition file keys](#classifier-definition-file-keys).

### Use the example's rating in a rule

A classifier takes its name from its folder. The example is saved at `.claude/classifiers/change_risk/def.yml`, so you write `repo/change_risk` in your policy file's rules.

To use the rating, compare it with a value in a rule's condition. For example, `if: "repo/change_risk = low"` is true when the model answered `low`. To require fewer people under that condition, see [Read a classifier's answer from a rule](#read-a-classifier’s-answer-from-a-rule).

## Classifiers Anthropic provides

Claude Approvals comes with prebuilt classifiers, `claude/code_review` and `claude/diff`. To use one, write its name in a condition in one of your rules.

### `claude/code_review`

`claude/code_review` tells a rule whether [Code Review](/docs/en/code-review) passed. For example, `if: "claude/code_review = pass"` is true while its answer is `pass`.

`claude/code_review` gives one of these answers:

| Answer | When |
| :- | :- |
| `pass` | A review finished with no [Important finding](/docs/en/code-review-pull-requests#severity-levels) open |
| `fail` | A review finished with an Important finding open |

You can read it in any condition, or list it under [`advisory`](/docs/en/approvals-policy#advisory).

You can also work with the review's findings:

* **To read the severity of its open findings**: write `claude/code_review.severity`, which is `none`, `minimal`, or `high`
* **To choose who can turn `fail` into `pass` by closing the Important findings**: name them in your policy's [`findings`](/docs/en/approvals-policy#findings) lists

### `claude/diff`

`claude/diff` tells a rule how much a pull request changed since an approval or an earlier answer. It answers `trivial`, `same_intent`, or `different`.

Read it in a condition under [`reuse`](/docs/en/approvals-policy#reuse), which says what continues to count after a push.

## Add a custom classifier

With a custom classifier, you write a question about a pull request, and a Claude model answers it. To check its answers before you merge it, [test it on past pull requests](/docs/en/eval-builder#test-a-claude-approvals-classifier).

You define the classifier in a file in your repository, then name it in a rule:

1. **Define the classifier**: create a folder under `.claude/classifiers/`, named in lower-case letters, digits, and `_`. In it, save a [`def.yml`](#classifier-definition-file-keys) that holds the question and the answers to pick from. In a rule, you write the folder `change_risk` as `repo/change_risk`.
2. **Name it under `advisory`**: in the root `.claude/approvals.yml`, pick a rule that has a `verdict` and whose `paths` match the files that you want judged, and list the classifier under that rule's [`advisory`](/docs/en/approvals-policy#advisory). Under `advisory`, the classifier runs and [is billed](#what-a-classifier-run-costs), and decides nothing.
3. **Merge both files**: open one pull request with both, and Claude comments on the pull request. If the rule that you edited is enforced, expect a warning that says "rules still hold on these files", which doesn't block the merge. Merge the pull request once the **Policy files in this change** section of that comment reports no refusal.
4. **Read its answers**: open a pull request that changes those files, and [look for the answer](#when-a-classifier’s-answer-appears) in Claude's comment.
5. **Let a rule depend on it**: once you trust the answers, [read them from a rule](#read-a-classifier’s-answer-from-a-rule).

### When a classifier's answer appears

After you merge a classifier's definition and the rule that names it, wait five minutes. Then open a non-draft pull request that changes a file matching the rule's `paths` patterns. Look for the classifier's line in one of these places:

* **Claude's comment**: under **Classifier results**
* **The Claude Approvals check's summary**: under **Advisory classifiers (not counted toward this verdict)**

At first, the line reads "no result recorded yet". A run can take up to 10 minutes, or longer where the classifier's `def.yml` sets a longer [time limit](#budget). Under an enforced rule, the line stays as it is when the run ends.

The answer shows the next time Approvals evaluates the pull request, for example when someone approves it or requests changes. The line then reads, for example, "`repo/change_risk`: reported `low` (advisory)".

* **The line still shows no result**: wait until the run's time limit is up, then have someone approve the pull request or request changes
* **Your classifier has no line**: check that the rule that names the classifier has a `verdict`, and that its `paths` match the file you changed

## Read a classifier's answer from a rule

To make a rule depend on a classifier's answer, write the classifier's name in a condition: the rule's own `if`, or the `if` of an [`override`](/docs/en/approvals-policy#override). Once `repo/change_risk` answers well under `advisory`, move its name into an override's `if`.

Keep the strict verdict on the rule itself, because the rule's verdict applies [when a run gives no answer](#what-a-rule-sees-when-a-classifier-run-gives-no-answer).

To require two people, or one when the `repo/change_risk` classifier answers `low`, write a rule like this one:

```yaml theme={null}
# .claude/approvals.yml
version: 1
rules:
  - purpose: "Two people. One is enough when the risk is low."
    paths: ["**"]
    verdict: { claude: comments, seats: 2 }
    override:
      - { if: "repo/change_risk = low", verdict: { claude: comments, seats: 1 } }
```

### Ways to read a classifier in a condition

A condition can read a classifier in these forms:

| Form | Example | Reads |
| :- | :- | :- |
| Name alone | `"repo/change_risk <= medium"` | The only output |
| `.output` | `"repo/api_review.breaking = yes"` | One output by name. Required when the classifier's definition has several |
| `.severity` | `"repo/api_review.severity >= high"` | The worst open finding, from `none`, `minimal`, `low`, `medium`, `high`, or `critical`. Needs `findings` in `tools` |
| `(input=value)` | `"claude/code_review(level=deep) = pass"` | A run with that input. Code Review's `level` is `quick`, `standard`, or `deep` |
| `= error`, `= incomplete` | `"repo/change_risk = error"` | How a run ended with no answer |

## Classifier definition file keys

Write a classifier's definition in `def.yml`, which can be up to 64 KiB. For a whole file, see [Example classifier definition](#example-classifier-definition).

You can write these keys in `def.yml`:

| Key | Required | Values |
| :- | :- | :- |
| `version` | Yes | `1`, as a bare number |
| `description` | Yes | One line, up to 1,000 characters |
| `model` | Yes | A model family in lower case, such as `opus` or `sonnet`, or the exact Claude API ID of a generally available model from the [models overview](https://platform.claude.com/docs/en/about-claude/models/overview). The model has to [support auto mode](/docs/en/permission-modes#eliminate-prompts-with-auto-mode) |
| `prompt` | This or `prompt.md` | The question. For a long one, save `prompt.md` beside `def.yml`, up to 512 KiB |
| [`outputs`](#outputs) | No | A map of output names to their types and values |
| [`inputs`](#inputs) | No | A map of input names that a rule can set |
| [`tools`](#tools) | No | A list |
| [`budget`](#budget) | No | `{ time, cost }` |

If you name a model family, the classifier's model, cost, and answers can change with no pull request. If you name an exact ID, the classifier stops loading when that model is retired. Your organization's list of allowed models applies to these runs.

### `outputs`

Give each output a `type`, and write names and values in lower-case letters, digits, and `_`. Don't name an output `severity`, and don't use `true`, `false`, `error`, `incomplete`, or `complete` as a value. Put quotes around `"yes"` and `"no"`.

| `type` | Also needs | [Operators](/docs/en/approvals-policy#if) in a condition |
| :- | :- | :- |
| `criteria` | `values`, a list of words | `=`, `!=` |
| `ordinal` | `values`, least first | All six |
| `numeric` | `min` and `max`, whole numbers | All six |

### `inputs`

An input is a value that a rule can set for a run. Define each input under `inputs` in `def.yml`, then set it from a rule in parentheses after the classifier's name, as in `repo/change_risk(rigor=thorough)`. Give each input a `default`, and either `values` or `min` and `max`, as in `rigor: { values: [quick, thorough], merge: right, default: quick }`. Say in your prompt what each value changes.

An input's `merge` says what happens when rules ask for different values on one pull request:

| `merge` | What runs |
| :- | :- |
| `left`, `right` | One run, with the word that stands earlier or later in `values` |
| `min`, `max` | One run, with the smaller or larger number |
| `list` | One run, with every word asked for |
| Omitted | A separate billed run for each value |

### `tools`

List an entry under `tools` to let a run do more:

| Entry | Lets a run | Limit |
| :- | :- | :- |
| `findings` | Read parts of the pull request's review threads, report findings as new ones, and resolve or reopen its own | 16 open threads |
| `comment` | Post one comment | 5,000 characters |
| `code` | Read files beyond the diff | Read-only |
| `labels` | Add labels that the repository already has, and remove the ones it added | 8 labels. None whose name starts with `approvals:` or `claude-` |
| `reviewers` | Add reviewers, and remove the ones it added | 8 reviewers |

The tools that you list also work on [pull requests from forks and outside contributors](/docs/en/approvals-pull-requests#pull-requests-from-forks-and-outside-contributors). A pull request's author can write text that steers how a run uses those tools.

In observe mode, a run keeps only `findings` and `code` from its `tools`. Approvals can list new findings in the comment that explains its verdict, in place of new review threads. That applies while your policy file, or every rule that names the classifier and matches a changed file, says [`mode: observe`](/docs/en/approvals-policy#rule-keys).

#### `labels`

Don't grant `labels` where a label gates a merge, a deploy, or a workflow. A label that a run adds is a real label on the pull request, and anything that reads labels can act on it.

For example, once a maintainer [vouches for a fork's commit](/docs/en/approvals-pull-requests#pull-requests-from-forks-and-outside-contributors), the pull request's text could steer a run into adding a `safe-to-test` label that starts a workflow with your secrets.

#### `reviewers`

Say in your prompt whom to add, by login. Where a rule that [applies](/docs/en/approvals-policy#how-rules-combine-into-one-verdict) [reads the classifier's answer](#read-a-classifier’s-answer-from-a-rule), the **Claude Approvals** check can wait for their approval, on top of [`seats`](/docs/en/approvals-policy#verdict). Name people who have write access. With a policy file in a subdirectory, [list the classifier only under `advisory`](/docs/en/approvals-policy#policy-files-in-subdirectories).

To remove a reviewer who can't approve, first merge a change to the classifier's prompt so that it stops adding that person, and allow five minutes. Then comment [`@claude approvals rerun`](/docs/en/approvals-pull-requests#comment-commands-for-approvals) on the pull request.

### `budget`

Set `time`, `cost`, or both under `budget`, as in `budget: { time: 300, cost: 5 }`. A run that reaches either limit stops, and a condition then reads `incomplete`. If you ask for more than the maximum, the run gets the maximum and Approvals warns you.

| Key | Unit | Default | Maximum |
| :- | :- | :- | :- |
| `time` | Whole seconds | `600` | `3600` |
| `cost` | Whole US dollars | `10` | `10` |

Approvals stops a run when its estimated spend reaches `cost`, and the bill can be higher. Under \$5, a run on a large pull request can stop before it answers.

## How a classifier run behaves

Your rule's result can depend on when its classifier runs, what the run can read, and whether it answers.

### When a classifier runs

A `repo/` classifier runs on a pull request only if you name it in a matching rule: in an `if`, an override's `if`, a `reuse` condition, or `advisory`. On a [pull request from a fork](/docs/en/approvals-pull-requests#pull-requests-from-forks-and-outside-contributors), `repo/` classifiers don't start before a maintainer vouches for the commit. For `claude/code_review`, see [when Approvals starts a review](/docs/en/approvals-setup#what-approvals-costs).

* **What can start a run**: a pull request opens ready for review, is marked ready, or is reopened. A run can also start when a push changes the diff, the pull request is retargeted, or someone [reruns the Claude Approvals check](/docs/en/approvals-pull-requests#comment-commands-for-approvals). After you merge a policy file change, such as one that [ends observe mode](/docs/en/approvals-setup#enforce-your-policy-and-require-claude-approvals), Approvals automatically evaluates some open pull requests, which can start a run on each.
* **Which definition runs**: the default branch's copy of the definition and prompt. A pull request's own copy doesn't run. The folder's files are [protected files](/docs/en/approvals-policy#protected-files).
* **A changed definition ends earlier answers**: an edit to `def.yml` or `prompt.md` counts once it's on the default branch. An open pull request keeps its check until its next evaluation, such as a push or a rerun. That evaluation drops the earlier answer, and the classifier can run again.
* **After a push that changes the diff**: an earlier answer can count in the cases listed under the [`reuse` key](/docs/en/approvals-policy#reuse), or where the push changes only [covered](/docs/en/approvals-policy#how-rules-combine-into-one-verdict) files whose rules don't name the classifier
* **After a run that read the commit messages**: any push can start another run
* **After three answers on the same diff**: a `repo/` classifier normally repeats its last answer. To let the classifier run again, push a commit that changes the diff, or merge a change to its definition or prompt
* **Order**: with `run: sequential`, the default, an override's classifiers normally wait for the overrides above it. With `run: parallel`, they can all start at once, which can bill runs that no verdict needed.

### What a classifier run can read and change

A `repo/` classifier's run is a Claude Code cloud session on Anthropic's infrastructure. If your organization requires self-hosted compute, a condition reads `error` in place of that run's answer.

Check what the session can read and what it can change:

* **What it can read**: the pull request's title, description, labels, author, commit messages, changed files, diff, approvals, and required reviewers, the classifier's earlier runs, your policy files, and the files under `.claude/classifiers/`. With `findings` in `tools`, it reads parts of the review threads
* **What `code` adds**: read-only copies of files at the pull request's head and on the default branch, without some files, such as `CLAUDE.md`, `AGENTS.md`, `.claude/`, `.mcp.json`, and files whose names end in `.pdf`
* **What it can change**: the session's GitHub access is read-only. Where [`tools`](#tools) lists an entry that writes, the run records what it asks for, and Approvals can carry it out after the run.

A run reads text that the pull request's author wrote, and that text can try to steer the classifier's answer. On paths that matter, [ask for a person](/docs/en/approvals-github-rules#ask-for-a-person-who-isn’t-an-author) in a rule that reads no classifier.

### What a rule sees when a classifier run gives no answer

When a run ends with no answer, a condition normally reads one of these values:

| A condition reads | When |
| :- | :- |
| `incomplete` | The run ended by itself without a usable answer, such as at its [time or cost limit](#budget) |
| `error` | The run failed to start, was broken off, or ran longer than the check waits |

In both cases, an override that needs the answer leaves the rule's own `verdict` in place. A rule's own `if` that needs the answer fails the **Claude Approvals** check, with the title **A classifier had no result**.

To choose another verdict, put [an override](/docs/en/approvals-policy#override) on `= error` or `= incomplete` above the overrides that read the answer. An override can't choose another verdict for a missing answer in a rule's own `if`. Move the comparison that reads the classifier from the rule's `if` into an override.

## What a classifier run costs

A run that calls a model is billed to your organization's usage credits, by tokens:

| Classifier | What's billed |
| :- | :- |
| A custom classifier, `repo/<name>` | Each run. That includes runs in observe mode, runs under `advisory`, and runs that end with no answer. After an error, Approvals can start the run again by itself, more than once, and each of those runs is billed |
| `claude/diff` | Each answer that calls a model |
| `claude/code_review` | Billed as [Code Review](/docs/en/code-review-costs) |

### Limit what a custom classifier costs

You can cap one run, cap the month, pick a lower-cost model, or start fewer runs:

* **Cap one run**: in the classifier's `def.yml`, add `budget: { cost: 5 }`. Approvals stops a run when its estimated spend reaches that many US dollars, and the bill can be higher. With no [`budget`](#budget), the cap is \$10
* **Cap the month**: set a [spend limit for classifier runs](/docs/en/approvals-setup#limit-what-a-policy-costs) at [**Organization settings > Usage**](https://claude.ai/admin-settings/usage), which takes an Owner role
* **Pick a lower-cost model**: in `def.yml`, change `model`, for example from `opus` to `sonnet`
* **Start fewer runs**: make your edits to `def.yml` and `prompt.md` in one pull request. After each merged edit, the classifier runs again at each open pull request's next evaluation

## Related resources

* [Claude Approvals policy file reference](/docs/en/approvals-policy): conditions, overrides, `reuse`, and `findings`
* [Set up Claude Approvals](/docs/en/approvals-setup): observe mode, enforcement, and spend limits
* [Troubleshoot Claude Approvals](/docs/en/approvals-troubleshooting): when a classifier gives no answer
* [Data usage](/docs/en/data-usage): how Anthropic handles data from Claude Code