# Claude Approvals and your GitHub rules
Source: https://code.claude.com/docs/en/approvals-github-rules

See how the Claude Approvals check works with required reviews, CODEOWNERS, and merge queues, what can merge without human review, and who can change a policy

[Claude Approvals](/docs/en/approvals) adds a check to the GitHub pull requests that it evaluates. The check reports who has to approve a pull request, following a [policy](/docs/en/approvals-policy), a file in your repository. The check blocks a merge only where you make it a required check in GitHub, and your branch rules decide what merges.

If you administer a repository or review its security, check how your policy and your GitHub settings work together before you [enforce the policy](/docs/en/approvals-setup#enforce-your-policy-and-require-claude-approvals):

* **[Merges without human review](#merges-without-human-review)**: the settings that allow them, and how to require approval from a person other than the authors
* **[Required reviews and CODEOWNERS](#required-reviews-and-codeowners)**: how GitHub's own review rules count Claude's approving review, and what to set
* **[Auto-merge and merge queues](#auto-merge-and-merge-queues)**: what can merge without anyone acting
* **[Who can change or loosen a policy](#who-can-change-or-loosen-a-policy)**: who can edit the policy file, stop requiring the check, or steer a classifier's answer

## Merges without human review

A pull request can merge without human review if the **Claude Approvals** check is optional in GitHub or the policy is in [observe mode](/docs/en/approvals-pull-requests#approvals-in-observe-mode). After you require the check and enforce the policy, a pull request can still merge without human review. Causes include the following:

* `seats: 0`
* `seats: 1`, which the author can fill
* A [`from` list](/docs/en/approvals-policy#people-lists) that admits bots
* A machine user, a user account that a script or an agent drives, which [can count as a person](/docs/en/approvals-policy#whether-a-pull-request’s-author-counts)
* A [`reuse`](/docs/en/approvals-policy#reuse) that keeps seats after a push
* Files that no rule covers, where GitHub counts the neutral result as passing
* An open pull request that still has its neutral check from observe mode, which GitHub counts as passing. [Rerun the check](/docs/en/approvals-setup#switch-from-observe-mode-to-enforcement) on it before it merges or [enters a merge queue](#auto-merge-and-merge-queues)
* A [classifier's](/docs/en/approvals-classifiers) answer that you use in the `if` condition of a rule or an override, or in a `reuse` condition, because [a pull request's text can steer](#classifier-answers-that-a-pull-request-can-steer) it. To limit what a steered answer can change, [add a rule that excludes authors](#ask-for-a-person-who-isn’t-an-author)

A push directly to the default branch gets no check. Require pull requests there in GitHub.

Claude's [approving review](/docs/en/approvals#find-claude-approvals-on-a-pull-request) can meet a GitHub branch rule that requires one approval.

### Ask for a person who isn't an author

To make the **Claude Approvals** check require approval on every path from one person other than the authors, add this file's rule to a root [policy file](/docs/en/approvals-policy) that you [enforce](/docs/en/approvals-setup#enforce-your-policy-and-require-claude-approvals):

```yaml theme={null}
# .claude/approvals.yml
version: 1
rules:
  - purpose: "A change takes one person who isn't an author."
    paths: ["**"]
    nested: inherit
    verdict:
      claude: comments
      seats: [{ count: 1, from: [humans, "!pr/authors"] }]
    advisory: [claude/code_review]
```

> [!WARNING]
>
> If you have an [organization policy](/docs/en/approvals-policy#organization-policy), a rule that you add to your repository can replace the organization's rules, even stricter ones. To keep an organization rule in force, [set `nested: inherit` on it](/docs/en/approvals-policy#organization-rules-and-repository-rules) in the organization policy before you add your rule. Setting `inherit` affects every repository that the organization rule matches.

Each part of the example rule does a job:

| Part of the rule | What it does |
| :- | :- |
| No `if` or `override` | No classifier's answer changes the rule |
| `claude: comments` | Approvals doesn't post Claude's approval |
| `nested: inherit` | The rule also applies under [policy files in subdirectories](/docs/en/approvals-policy#policy-files-in-subdirectories). A parent policy file can bypass it with [`nested: bypass`](/docs/en/approvals-policy#rule-keys) |
| `humans` | A [machine user](/docs/en/approvals-policy#whether-a-pull-request’s-author-counts), a user account that a script or an agent drives, can fill this seat. To keep one out, add its login, as in `[humans, "!pr/authors", "!acme-ci"]` |
| `"!pr/authors"` | Excludes the pull request's [known authors](/docs/en/approvals-policy#whether-a-pull-request’s-author-counts). On a fork's pull request, Approvals can miss who pushed |
| `advisory` | [Keeps automatic Code Reviews](/docs/en/approvals#keep-automatic-code-reviews) |

For paths that need more people, copy the rule, narrow `paths`, and raise `count`.

## Required reviews and CODEOWNERS

The following table shows how GitHub's review settings work with your Approvals policy, and what to set:

| GitHub setting | How it works with Approvals | What to do |
| :- | :- | :- |
| Required approvals | GitHub can count Claude's approving review as one approval. GitHub doesn't count an author who fills a seat, or an [`@claude approve`](/docs/en/approvals-pull-requests#comment-commands-for-approvals) comment | Where you require the **Claude Approvals** check, require no more than one approval in GitHub, and ask for more people in `seats`. Otherwise a pull request can stay blocked after the **Claude Approvals** check passes |
| CODEOWNERS | A branch rule can require a Code Owner's review | To name owners in your policy, use a [people list](/docs/en/approvals-policy#people-lists) in `seats` on their paths |
| Stale approvals | Claude posts its approving review on one commit, and GitHub can continue to count that review until it's dismissed. Approvals normally asks GitHub to dismiss the review when Approvals evaluates the next push, and GitHub can [refuse](/docs/en/approvals-pull-requests#approvals-waits-for-people) | On branches that require approvals, turn on **Dismiss stale pull request approvals when new commits are pushed** or **Require approval of the most recent reviewable push** |

## Auto-merge and merge queues

If you use GitHub auto-merge or a merge queue with a policy that doesn't require a person's approval, a change can merge without anyone acting. To have the check ask for a person who isn't an author on every path, [add this rule](#ask-for-a-person-who-isn’t-an-author), and require the **Claude Approvals** check.

Approvals doesn't evaluate the commits that a merge queue creates:

* **The queue's commits**: Approvals normally marks them as passed, with the title **Stamped for merge queue**. If the pull request was last evaluated in [observe mode](/docs/en/approvals-pull-requests#approvals-in-observe-mode), the commit's check normally ends neutral, which GitHub counts as passing, and the title starts **(observe mode)**
* **Entry to the queue**: GitHub's own rule decides it, normally after the pull request's required checks pass. A pull request can also enter while the check is still running. If the check doesn't pass after that, remove the pull request from the queue
* **Pull requests that were only observed**: after you start enforcing the policy, [rerun the check](/docs/en/approvals-setup#enforce-your-policy-and-require-claude-approvals) on each open pull request before you queue it. If you queue a pull request before you rerun the check, it can merge without meeting the policy
* **The app's permission**: ask an owner of your GitHub organization to accept the Claude GitHub App's [**Merge queues** permission](/docs/en/github-actions#github-app-permissions). Without it, the queue's commits get no check, so where GitHub requires the check, entries wait

## Who can change or loosen a policy

A policy is a file in your repository, so your GitHub permissions decide who can change it.

| Who | What they can do |
| :- | :- |
| Anyone who can merge into the default branch | Change a policy file. A policy file is a [protected file](/docs/en/approvals-policy#protected-files): a pull request that changes it can need a person with write access, who can be the pull request's author. A [machine user](/docs/en/approvals-policy#whether-a-pull-request’s-author-counts) counts as a person |
| Anyone who can create a `claude-config` repository in your GitHub organization, or push to the default branch of your [config repository](/docs/en/approvals-policy#organization-policy) | Set the organization's rules, or bypass your repository's rules with `nested: bypass` |
| An Owner role in the Claude organization | Pick another config repository, or turn off the organization policy |
| A GitHub repository admin | Stop requiring the **Claude Approvals** check in the repository's own branch rules |
| A [Claude Ship admin](/docs/en/claude-ship#delegate-claude-ship-administration) | Turn off the organization policy, or [turn off Approvals](/docs/en/approvals-setup#turn-off-approvals) |
| Anyone who can bypass every rule that requires the check | Merge past the check |
| An [Owner role](/docs/en/server-managed-settings#access-control) in the Claude organization | [Turn off Approvals](/docs/en/approvals-setup#turn-off-approvals) for a GitHub organization, a repository whose **Edit** dialog shows **Claude Approvals**, or the whole Claude organization |

### Classifier answers that a pull request can steer

Approvals applies the policy files and your classifier definitions from the default branch. A pull request's [author's text](/docs/en/approvals-classifiers#what-a-classifier-run-can-read-and-change) can steer a classifier's answer.

Where a rule's `if`, an override's `if`, or a `reuse` condition reads an answer, a steered answer can lower what the pull request needs. To ask for one person who isn't an author on every path, [add this rule](#ask-for-a-person-who-isn’t-an-author).

## Related resources

* [Set up Claude Approvals](/docs/en/approvals-setup): enforce a policy and require the **Claude Approvals** check
* [Claude Approvals policy file reference](/docs/en/approvals-policy): seats, people lists, and protected files
* [Claude Approvals classifiers](/docs/en/approvals-classifiers): what a classifier's run can read and change