# Claude Approvals policy file reference
Source: https://code.claude.com/docs/en/approvals-policy

Reference for the Claude Approvals policy file, `.claude/approvals.yml`: its keys, how rules combine, how approvals count, and an example policy.

A policy file, `.claude/approvals.yml`, tells [Claude Approvals](/docs/en/approvals) who has to approve a pull request and when Claude may approve it.

> [!NOTE]
>
> To find out what the title of the **Claude Approvals** check on your pull request means, see [Work with Claude Approvals on a pull request](/docs/en/approvals-pull-requests).

## How a policy file works

A policy file is a list of rules. In each rule, you name files under the `paths` key and say what a pull request that changes them needs, such as how many people have to approve.

This example is the starter policy from [Set up Claude Approvals](/docs/en/approvals-setup#let-claude-approve-when-code-review-passes). Once you enforce it, a change needs two people, or one person when Claude's review passes:

```yaml theme={null}
# .claude/approvals.yml
version: 1
mode: observe
rules:
  - purpose: "A change takes two people. When Claude's review passes, one is enough and Claude approves."
    paths: ["**"]
    verdict: { claude: comments, seats: 2 }
    override:
      - { if: "claude/code_review = pass", verdict: { claude: approves, seats: 1 } }
  - purpose: "A change in a .claude folder takes two people."
    paths: ["**/.claude/**"]
    nested: inherit
    verdict: { claude: comments, seats: 2 }
```

These lines set what the policy does:

| Line | What it does |
| :- | :- |
| [`mode: observe`](#top-level-keys) | The **Claude Approvals** check shows what the rules would decide. Delete the line to enforce them |
| [`paths: ["**"]`](#paths) | The first rule matches every file |
| [`verdict`](#verdict) | Two people have to approve, and [the author can count as one](#whether-a-pull-request’s-author-counts). Claude comments |
| [`override`](#override) | While [`claude/code_review`](/docs/en/approvals-classifiers#classifiers-anthropic-provides) reads `pass`, one person, who can be the author, is enough and Claude can approve |
| `paths: ["**/.claude/**"]` | The second rule matches the files under any `.claude/` directory, which include the policy file |
| [`nested: inherit`](#policy-files-in-subdirectories) | Once you enforce the policy, keeps the second rule in force in subdirectories that have their own policy file |

Once you enforce the policy, a change to a file under `.claude/` still needs two people when Claude's review passes. The file matches both rules, and Approvals [takes the strictest of the verdicts that apply](#how-rules-combine-into-one-verdict).

## Where to put a policy file

Save the policy file as `.claude/approvals.yml` in your repository's root, and merge it into the default branch. Approvals reads policy files from the default branch, so the file's rules apply once it's merged.

You can also name the file `.claude/approvals.yaml`, which Approvals reads where the `.yml` file is absent.

### When a change to a policy file takes effect

When you change a policy file in a pull request, Approvals evaluates that pull request with the rules on the default branch.

Once the change merges, new pull requests get the new rules, and open ones get them from their next evaluation. Approvals can read the earlier copy for a few minutes more. To evaluate an open pull request now, comment [`@claude approvals rerun`](/docs/en/approvals-pull-requests#comment-commands-for-approvals).

### Policy files in subdirectories

To give a directory its own rules beside the root policy file, add a `.claude/approvals.yml` inside it, such as `services/billing/.claude/approvals.yml`.

For each changed file, Approvals walks up from that file's directory. The deciding policy file is the first enforcing one that covers the changed file and contains a rule with a `verdict` key that [applies](#how-rules-combine-into-one-verdict) to that file.

* **The nearest policy file decides**: it can ask for less than the root policy file. Above it, rules marked `nested: inherit` still count. A parent policy file can [bypass it](#how-rules-combine-into-one-verdict) with `nested: bypass`.
* **`paths` start at the directory**: in `services/billing/.claude/approvals.yml`, write `api/**` to match the files under `services/billing/api/`
* **`locals` reach down**: in a policy file, you can use the locals of the policy files above it
* **Each policy file has its own `mode`**: while the root policy file observes, none of its rules count under a directory's enforcing policy file, the `nested: inherit` rules included
* **Some custom classifiers go only under `advisory`**: that's a classifier whose [`tools`](/docs/en/approvals-classifiers#tools) list `reviewers` or `labels`, or that has an [input](/docs/en/approvals-classifiers#inputs) with no `merge`. List it in an enforced rule with no `if`. If a rule reads its result, the check on pull requests under a directory's policy file can read **Cannot evaluate: classifier outside advisory**

## Policy file syntax

Follow this syntax in every part of a policy file:

* **Keys and fixed values**: write keys, and fixed values such as `observe` and `approves`, in lower case. Approvals refuses a file that has an unknown key
* **Purposes, patterns, and conditions**: put double quotes around every purpose, `paths` pattern, and condition
* **`!` items**: put double quotes around each `"!"` item outside a condition, and single quotes around one inside a condition. Approvals refuses a file that has an unquoted `!` item
* **YAML**: keep the file to one YAML document, or Approvals refuses the file. Anchors, aliases, and `!!` tags get at least a warning

## Top-level keys

Write these keys at the top level of the file:

| Key | Required | Values | Default | Description |
| :- | :- | :- | :- | :- |
| `version` | Yes | `1` | | The schema version, as a bare number |
| `rules` | Yes | List of [rules](#rule-keys) | | Write them in any order |
| `mode` | No | `enforce`, `observe` | `enforce` | `observe` shows what the rules would decide and applies to every rule in the file. See [Approvals in observe mode](/docs/en/approvals-pull-requests#approvals-in-observe-mode) |
| `nested` | No | `overwrite`, `inherit`, [`bypass`](#organization-rules-and-repository-rules) | `overwrite` | The default for this file's rules. See [Policy files in subdirectories](#policy-files-in-subdirectories) |
| `run` | No | `sequential`, `parallel` | `sequential` | The default for this file's rules. See [When a classifier runs](/docs/en/approvals-classifiers#when-a-classifier-runs) |
| `locals` | No | Map of names to values | | Values to reuse. See [`locals` and `use`](#locals-and-use) |

## Rule keys

To add a rule to your policy file, give the rule the `purpose` and `paths` keys, and at least one of the `verdict`, `advisory`, and `findings` keys.

You can write these keys on a rule:

| Key | Type | Default | Description |
| :- | :- | :- | :- |
| `purpose` | One line of text | Required | Why the rule exists |
| [`paths`](#paths) | List of patterns | Required | The changed files that the rule matches |
| [`verdict`](#verdict) | Map | | What Claude does and who has to approve |
| [`if`](#if) | Condition | `true` | The rule applies only while the condition is true |
| [`override`](#override) | List | | Other verdicts, each under a condition |
| [`advisory`](#advisory) | List of classifiers | | Classifiers to run without making a rule depend on their answers |
| [`reuse`](#reuse) | Condition or map | | Which earlier [approvals](#earlier-approvals-after-a-new-push) and [classifier answers](/docs/en/approvals-classifiers#when-a-classifier-runs) still count after a push that changes the diff |
| [`findings`](#findings) | Map | No list | Who may close a classifier's finding |
| [`use`](#locals-and-use) | List of `"@name"` | | Locals whose keys are copied into the rule |
| `mode` | `enforce`, `observe` | The file's | Only an enforced rule [applies to or covers](#how-rules-combine-into-one-verdict) a file |
| `nested` | `overwrite`, `inherit`, `bypass` | The file's | `inherit` keeps the rule in force under the policy files below. On a rule with a `verdict`, [`bypass`](#organization-rules-and-repository-rules) applies the rule in place of their rules and this file's `overwrite` rules |
| `run` | `sequential`, `parallel` | The file's | Whether the rule's own classifiers start in turn or together |

### `paths`

Write each pattern as a path from the directory that holds the `.claude` folder. A moved file counts at its old path and its new one.

| Pattern | Matches |
| :- | :- |
| `*` | Any characters within one folder |
| `**` | Any number of folders, dot folders too. It has to be a whole segment, as in `**/*.go` |
| `{a,b}`, `[ab]`, `?` | Alternatives, one character of a set, and any one character |
| `infra/**` | Every file in the folder. A bare `infra` matches no file in it, and `infra/` is refused |
| `*.md` | Markdown files beside the policy file's `.claude` folder. For any depth, write `**/*.md` |
| `"!docs/**"` | Takes the files out of this rule only. A rule needs at least one pattern with no `!` |

### `if`

Write a condition as `true`, `false`, or one double-quoted string with a fact's or a classifier's name on the left, such as `"pr/files_changed > 50"`.

* **Operators**: `=`, `!=`, `<`, `<=`, `>`, `>=`
* **Joining**: `AND` and `OR` in capitals. Use parentheses to mix the two.
* **Lists**: write `ANY` or `ALL` before `pr/authors` and `pr/approved_by`. To test for an empty list, omit both, as in `"pr/approved_by = empty"`.
  * **The condition makes the verdict lighter**: use `ALL pr/authors`. With `ANY`, one listed author relaxes the rule for everyone else's commits.
  * **The condition makes the verdict stricter**: use `ANY pr/authors`. With `ALL`, one unlisted author switches the condition off.
* **Quotes**: single quotes around a login, a branch pattern, or a whole `!` item in a [list of people](#people-lists), as in `"ANY pr/authors = [humans, '!acme/interns']"`. No quotes around a team, a `bot:` name, or a fact without a `!`, as in `"ALL pr/authors = ['ana-acme', acme/payments]"`
* **Classifiers**: `claude/code_review = pass`, `repo/change_risk <= medium`, and the other forms under [Read a classifier's answer from a rule](/docs/en/approvals-classifiers#read-a-classifier’s-answer-from-a-rule)

A fact comes from the pull request or its repository:

| Fact | Example | Holds |
| :- | :- | :- |
| `pr/files_changed`, `pr/files_added`, `pr/files_removed` | `"pr/files_changed > 50"` | Counts over the whole pull request |
| `pr/diff_lines` | `"pr/diff_lines <= 20"` | Changed lines in the whole pull request. One binary file, such as an image, can put the count above any number that you set |
| `rule/files_changed`, `rule/files_added`, `rule/files_removed` | `"rule/files_changed = pr/files_changed"` | Counts among the files that this rule's `paths` match |
| `pr/authors` | `"ALL pr/authors = bot:dependabot"` | The [known authors](#whether-a-pull-request’s-author-counts): accounts that wrote or pushed a commit, and the account that opened the pull request. For commits from cloud sessions, see [People lists](#people-lists) |
| `pr/opened_by` | `"pr/opened_by = acme/release"` | The account that opened the pull request. After someone else pushes to a bot's pull request, an override on `pr/opened_by = bot:dependabot` stops lowering what the rule asks for |
| `pr/approved_by` | `"ANY pr/approved_by = acme/security"` | Accounts with write access that approved the current diff, except authors and Claude. A bot counts only if the [people list](#people-lists) on the right of the condition includes it. Also takes `= empty` and `!= empty`, with no `ANY` or `ALL` |
| `pr/base` | `"pr/base = 'release/**'"` | The branch that the pull request targets |
| `settings/repo_visibility` | `"settings/repo_visibility = public"` | The repository's visibility: `public`, `internal`, or `private`. |

If you give a rule an `if` key, add a second rule for the same files, with a `verdict` key and no `if` key. The second rule still [applies](#how-rules-combine-into-one-verdict) when the condition is false.

In this example, a pull request that changes more than 50 files takes two people, and a smaller one takes one:

```yaml theme={null}
# in .claude/approvals.yml, under rules
  - purpose: "A large change takes two people."
    paths: ["src/**"]
    if: "pr/files_changed > 50"
    verdict: { claude: comments, seats: 2 }
  - purpose: "Every change takes one person."
    paths: ["src/**"]
    verdict: { claude: comments, seats: 1 }
```

### `verdict`

To set what Claude does and who has to approve, write the `claude` and `seats` keys in a rule's `verdict` map:

| Field | Values | Description |
| :- | :- | :- |
| `claude` | `approves` | Claude can post an approving review once the **Claude Approvals** check passes, if [every rule that applies says so and every changed file is covered](#how-rules-combine-into-one-verdict) |
| `claude` | `comments` | Claude withholds its approval |
| `claude` | `blocks` | The check fails. Omit the `seats` key |
| `seats` | `0` to `16`, or a list of up to eight sets | How many [accounts](#how-people’s-approvals-are-counted) the rule requires. The author [can be one of them](#whether-a-pull-request’s-author-counts) |
| `max_age` | A whole number and `s`, `m`, `h`, or `d`, from `1m` to `83d` | How long an evaluation's results count. After that, the check fails with the title **Results are older than the policy allows** |

To choose who counts, write the `seats` key as a list of sets, and give each set these keys:

* **`count`**: how many accounts the set requires, from `1` to `16`
* **`from`**: a [people list](#people-lists) of the accounts that count

The form `seats: N` is short for `seats: [{ count: N, from: humans }]`. Every set has to reach its count, and one person can count in several sets.

### People lists

A people list names accounts. Write one as a set's `from` under [`seats`](#verdict), or under [`findings`](#findings), as one item or as a list in brackets. Only accounts with write access to the repository count.

| Item | Means |
| :- | :- |
| `humans` | Every person, authors included, and every machine user, which is a user account that a script or an agent drives. Excludes the `claude` account, which Claude's cloud sessions commit as |
| `bots` | Every bot and GitHub App, Claude's apps and `github-actions` included |
| `everyone` | `humans` and `bots` together. Write it alone, with no brackets |
| `nobody` | Nobody. Write it alone, under `findings` only |
| `ana-acme` | One login. In a condition, put it in single quotes |
| `acme/payments` | A team of the repository's GitHub organization |
| `bot:dependabot` | One bot, with no `[bot]` suffix. `bot:claude` means Claude's apps |
| `pr/authors`, `pr/opened_by` | The accounts that the fact holds |
| `"!pr/authors"` | Takes accounts away. Quote it, with single quotes in a condition, and put it beside an item with no `!` |

If a set's `from` list includes Claude, for example through `bots`, `everyone`, or `bot:claude`, and every applicable verdict says `approves`, Approvals can count Claude toward that set. The **Claude Approvals** check can then pass without human review.

In a [condition](#if) on `pr/authors`, `bot:claude` can match Claude's apps. On github.com, it can also match commits that a [cloud session](/docs/en/claude-code-on-the-web) made and signed. With `ALL`, the list also has to include every other account in `pr/authors`, such as the person who opened the pull request. The condition then matches pull requests that those accounts wrote without Claude too.

> [!WARNING]
>
> Anyone with write access can have a cloud session commit code of their choice, and that commit can match `bot:claude`. Approvals can't tell whose cloud session made a commit.

### `override`

An override changes its rule's verdict while the override's own `if` is true. Approvals reads the `override` list from the top, and the first true override applies.

| Key | Required | Description |
| :- | :- | :- |
| `if` | Yes | A [condition](#if) |
| `verdict` | At least one of these three | Each field that you write here replaces the rule's. `seats` is replaced as a whole |
| `reuse`, `findings` | At least one of these three | Replaces the rule's whole value |
| `purpose`, `use` | No | As on a rule. Here `use` can copy `verdict` and `findings` |

When an override's `if` reads a classifier, the **Claude Approvals** check normally waits for the classifier's run:

* **The run is still going**: the check stays in progress. It can finish early when the approvals already meet every verdict that the rule could still pick, unless the classifier's `tools` list [`reviewers`](/docs/en/approvals-classifiers#reviewers). With a policy file in a subdirectory, [list such a classifier only under `advisory`](#policy-files-in-subdirectories)
* **You [reran one classifier](/docs/en/approvals-pull-requests#rerun-one-classifier)**: its earlier answer can count until the new one arrives
* **The run ended with no answer**: Approvals stops reading at that override and applies the rule's own verdict, so put the strict verdict on the rule.

To catch a missing answer, add an override whose condition tests the classifier for `= error` or `= incomplete`. Put it above the overrides that read the answer.

> [!WARNING]
>
> A pull request's author can force a classifier's result to `error` or `incomplete`, even after an answer such as `fail`.

In a rule's own `if`, a comparison with no answer fails the check, whoever approves, unless another part of the condition settles it.

### `advisory`

To run classifiers without making a rule depend on their answers, list their names or calls under `advisory`, such as `[claude/code_review, repo/change_risk]`.

To keep Code Review's automatic reviews, list `claude/code_review` under `advisory`, or read it in an `if`, in a rule that matches the files you want reviewed. If a rule that names a classifier has an `if` or is in observe mode, give the rule a `verdict`.

You can be billed for the classifiers that you list under `advisory`:

* **A `repo/` classifier**: each [run](/docs/en/approvals-classifiers#when-a-classifier-runs) is billed
* **`claude/code_review`**: you can be [billed for a review at each push](/docs/en/approvals-setup#what-approvals-costs), even where Code Review is off or [set to review less often](/docs/en/code-review-setup#set-when-reviews-run)

To let Approvals reuse a classifier's earlier review or answer after a push, write a condition for that classifier under [`reuse`](#reuse) in an enforced rule. Some pushes can still get a new, billed review.

### `reuse`

Use the `reuse` key to say which earlier approvals and classifier answers continue to count after a push that changes the diff. In its condition, you can read the [`claude/diff`](/docs/en/approvals-classifiers#classifiers-anthropic-provides) classifier, which rates how much the pull request changed since an approval or an earlier answer.

This example can keep people's approvals when that rating is `trivial` or `same_intent` and Claude's review of the new commit passes:

```yaml theme={null}
# in .claude/approvals.yml, on a rule
    reuse:
      seats: "claude/diff <= same_intent AND claude/code_review = pass"
```

Write `reuse` in one of these forms:

| Form | Can keep |
| :- | :- |
| `seats: <condition>` | People's approvals |
| `<classifier>: <condition>` | That classifier's earlier answer |
| `reuse: <condition>` | People's approvals, and earlier answers from the classifiers that the rule reads or lists under `advisory` |
| `false` | Nothing, once a push changes one of the rule's files, except [what can still count after a push](#what-can-still-count-after-a-push) |

To remove the rule's `reuse` value in an override, write `reuse: unset`.

Before you rely on `reuse`, check these cases:

* **Every rule that matches the files**: write the `reuse` key on each of them
* **When `claude/diff` gives no answer**: a condition that reads it keeps nothing
* **After a dismissal or a force-push**: if the rules on the changed files use the example, an approval stops counting when GitHub dismisses it at a push. It also stops counting after a force-push that changes the diff and replaces the approved commit, as a rebase, amend, or squash does. You can keep those approvals with a `seats` condition whose only classifier is `claude/diff`, such as `"claude/diff <= same_intent"`.
* **Protected files**: if your `reuse` key keeps approvals, a pull request's author can get an approval, then edit a [protected file](#protected-files) and merge that edit without human review. To stop the earlier approval from counting, [add a rule for that file](#stop-reusing-approvals-after-a-protected-file-changes).
* **Earlier authors count too**: if your `reuse` key keeps approvals, authors who [counted without approving](#whether-a-pull-request’s-author-counts) at an earlier commit can continue to count. Two such authors can meet `seats: 2` without anyone approving. To prevent that, exclude authors in the rule's verdict and overrides, as in `seats: [{ count: 2, from: [humans, "!pr/authors"] }]`.
* **Pushes to other files**: once a policy file has a `reuse` key, a person's approval can still count after a push that changes only files where it couldn't count. Files whose rules name only other approvers are one example.

#### What can still count after a push

Even if your policy file omits the `reuse` key or sets it to `false`, some approvals and answers can still count after a push, including:

* Earlier approvals and answers, if the push changes only files that no rule [matches](#how-rules-combine-into-one-verdict)
* An [approval](#earlier-approvals-after-a-new-push), a Code Review pass, or a `repo/` or `org/` classifier's answer, if the diff returns to the version that it was given on

### `findings`

A classifier can report findings as review threads, and a condition can read the severity of the open ones as `.severity`. Use the `findings` key to say who may close a finding, by resolving its thread or with [`@claude approvals resolve`](/docs/en/approvals-pull-requests#comment-commands-for-approvals).

A person can lower `.severity` by resolving a finding only if a rule's `findings` key lists who may close findings.

> [!WARNING]
>
> Listed users can lower `.severity` and pass a failed review by closing findings with nothing fixed. Keep your `findings` lists short.

This example lets the `acme/leads` team close Code Review's findings, excluding the pull request's authors:

```yaml theme={null}
# in .claude/approvals.yml, on a rule with no if, beside verdict
    findings:
      resolution:
        claude/code_review: [acme/leads, "!pr/authors"]
```

Under the `findings` key, write a `resolution` key with one of these values:

| Value | Meaning |
| :- | :- |
| A [people list](#people-lists) | One list for every classifier's findings. `resolution: humans` lets people with write access close them, the author included |
| A map of classifier names to lists | A list for each classifier |
| A list of sets, each `{ if, from }` | Each set's `if` condition can read `finding/severity`, as in `{ if: "finding/severity >= high", from: acme/leads }`. When your conditions read only `finding/severity`, the first set whose condition is true decides. End with a set that omits the `if` key |
| `nobody` | A person's resolve alone leaves the finding open. A classifier can close its own findings |

To choose who can close findings, write the `findings` key on a rule that meets these conditions:

* It omits the `if` key
* It [covers](#how-rules-combine-into-one-verdict) the finding's file
* It's in the [policy file that decides](#policy-files-in-subdirectories) for that file

A person's resolve alone closes a finding only if every list that applies to that file includes them.

A failed `claude/code_review` is one answer for the whole pull request. Check every changed file under a rule that compares that answer, as in `claude/code_review = pass`:

* **Every file's lists admit the person who resolves**: once every Important finding of the review is closed, it can read `pass`, with no new review
* **One file's lists don't admit the person who resolves, or that file has `nobody` or no list**: that person's resolve leaves the review `fail`. Write a list for that file that admits the person.

### `locals` and `use`

To reuse a value, name it under `locals` at the top of the policy file. Then write `"@name"` where the value belongs, or copy a whole map into a rule with `use`.

In this example, `payments_owner` names one set of people, and `strict` names a whole verdict that the first rule copies with `use`:

```yaml theme={null}
# .claude/approvals.yml
version: 1
locals:
  payments_owner: { count: 1, from: [acme/payments, "!pr/authors"] }
  strict:
    verdict: { claude: comments, seats: [{ count: 2, from: humans }, "@payments_owner"] }
rules:
  - purpose: "The payments API takes two people, one of them a payments owner."
    paths: ["services/payments/api/**"]
    use: ["@strict"]
  - purpose: "Everything else takes two people."
    paths: ["**"]
    verdict: { claude: comments, seats: 2 }
```

Check what a local can hold and where you can use it:

* **What a local holds**: text, a number, `true` or `false`, a list, or one map
* **As a whole value**: write `"@name"` as the value of `paths`, a people list, `seats`, `verdict`, or `override`
* **As a list item**: write `"@name"` as one item of `paths`, a people list, or `seats`
* **Inside a condition**: write the name unquoted, as in `"pr/files_changed > @many"`

The `use` key follows these rules:

* **Keys it copies**: `verdict`, `override`, `if`, `paths`, `reuse`, `advisory`, and `findings`
* **Values you set on the rule**: replace the copied ones key by key inside `verdict`, `findings`, and a `reuse` map, and as a whole for any other key

## How rules combine into one verdict

Approvals takes the strictest of the verdicts that apply: `blocks` outranks `comments`, which outranks `approves`, and every rule's `seats` requirement has to be met.

Which verdicts apply depends on whether a rule matches, applies to, or covers a changed file:

* **Matches**: the rule's `paths` list includes the file and no `"!"` item takes it out
* **Applies**: the rule matches, its [`mode`](#rule-keys) is `enforce`, and its `if` condition is true or absent
* **Covers**: the rule matches, its `mode` is `enforce`, and it has a `verdict`. It covers the file whatever its `if` condition says, unless that condition excludes the repository's visibility.

Approvals picks a policy file, then rules, then verdicts:

1. **The policy file**: for each changed file, the [nearest enforcing one](#policy-files-in-subdirectories) that covers it and contains a rule with a `verdict` key that applies.
2. **The rules**: the ones that apply to each changed file, in that policy file or marked `nested: inherit` in a policy file higher up. If a [`nested: bypass`](#rule-keys) rule with a `verdict` applies, it bypasses the `overwrite` rules in that rule's policy file and all rules in the policy files below it.
3. **Each rule's verdict**: its own, or its first true [`override`](#override).
4. **One verdict for the pull request**: the strictest across all changed files. One person can count in several rules, and results expire at the shortest [`max_age`](#verdict).

Under an enforced policy, these cases end another way:

| Case | What happens |
| :- | :- |
| No rule covers a changed file | Approvals sets requirements for the covered files only, but can still require one person for a [protected file](#protected-files) |
| No rule covers any changed file | Normally no check appears. If GitHub requires the check on the default branch, it normally ends neutral, with the title **Nothing ran, not blocking: no file is covered**. GitHub counts that as passing |
| The `if` condition is false in every rule that covers a changed file, and the file isn't [protected](#who-has-to-approve-a-change-to-a-protected-file) | The check fails, with a title such as **No rule applies to "src/app.go"** |
| A file moves between a path that rules cover and one that they don't | Claude comments that Approvals did not run. If GitHub requires the check, you need permission to bypass that requirement to merge |

To avoid these cases, cover every path with root rules that omit the `if` key, as the first rule of the [starter policy](#how-a-policy-file-works) does.

## How people's approvals are counted

An approval can count when an account with write access gives it in a GitHub review or an [`@claude approve`](/docs/en/approvals-pull-requests#comment-commands-for-approvals) comment. It has to be on the latest commit, or on an earlier one that [still counts](#earlier-approvals-after-a-new-push).

### Whether a pull request's author counts

If a person with write access opened the pull request, the author can count as one of the required approvers without approving, in a [`seats` set](#verdict) that includes them. The author can meet `seats: 1` alone, except on [a fork's or an outside contributor's pull request](/docs/en/approvals-pull-requests#pull-requests-from-forks-and-outside-contributors).

The author who counts can be a person, a bot, or a machine user:

* **Person**: at the commit that the pull request was opened with, the person who opened it can count. After a later push, the person who both wrote and pushed the latest commit can count.
* **Person who pushes from a cloud session**: on a pull request that you opened, you can still count unless the pull request changes a [protected file](#protected-files). The [cloud session](/docs/en/claude-code-on-the-web) has to make and sign the latest commit, and push it with your github.com account.
* **Bot**: as an author, a bot counts without approving only in a set that includes it, on a pull request that it opened and whose latest commit it pushed.
* **Machine user**: an agent that works under a user account other than `claude` can count as a person does. It can be the one person that a [protected file](#protected-files) needs.

#### Exclude authors or a machine user

To keep accounts out of a [`seats` set](#verdict), list them with `"!"`:

* **Authors**: write `seats: [{ count: 1, from: [humans, "!pr/authors"] }]`.
* **A machine user**: take its login out of the rule's set, as in `[humans, "!acme-ci"]`. For protected files, put that set in a rule whose `paths` name them, marked `nested: inherit`.

The `"!pr/authors"` item excludes the known authors, meaning the accounts that GitHub names as having written or pushed a commit or opened the pull request. On a [fork's pull request](/docs/en/approvals-pull-requests#pull-requests-from-forks-and-outside-contributors), Approvals can miss who pushed.

When you exclude the known authors, these people can still approve:

* Someone named only in a `Co-authored-by` line
* Someone whose agent wrote and pushed the commits and opened the pull request under another account

### Earlier approvals after a new push

A new push affects earlier approvals in these ways:

* **The diff's text matches the approved version**: an earlier approval that GitHub hasn't dismissed can count
* **The diff's text differs from the approved version**: earlier approvals can stop counting. To keep some of them, write the [`reuse`](#reuse) key in the policy

Approvals normally [asks GitHub to dismiss](/docs/en/approvals-github-rules#required-reviews-and-codeowners) Claude's own approval when it evaluates the push, and Claude approves the new commit only if the **Claude Approvals** check passes again.

## Protected files

A protected file is Approvals' term for a file that controls how pull requests are reviewed, such as the policy file itself. An edit to one can weaken the review of later pull requests.

If a rule covers a protected file, Approvals [requires a person](#who-has-to-approve-a-change-to-a-protected-file) on a change to that file. The list of protected files is built in:

* **Policy and classifier files**: every policy file, and everything under `.claude/classifiers/`
* **Review instructions**: `REVIEW.md` at the repository's root
* **Git files**: `.gitmodules`, `.gitattributes`, symlinks, and submodule pointers
* **Code owners**: any file named `CODEOWNERS`

Don't rely on other files being protected. Write a rule for the ones that matter to you, such as the `.github` folder, `CLAUDE.md`, `AGENTS.md`, `.mcp.json`, and the rest of the `.claude` folder.

### Who has to approve a change to a protected file

The person that Approvals asks for can be the pull request's author:

| Pull request | Who has to approve |
| :- | :- |
| A rule covers the protected file | At least one person with write access |
| No rule covers the protected file | Can need one person, or nobody |
| It changes a policy or classifier file in [observe mode](/docs/en/approvals-pull-requests#approvals-in-observe-mode) | Can need one person |

### Stop reusing approvals after a protected file changes

If your policy [reuses approvals](#reuse), an approval can still count after a push adds a change to a protected file. To stop that approval from counting, add a rule for the protected file to your root policy file. Omit the `reuse` key from that rule only.

In this example, `nested: inherit` keeps the rule in force under [policy files in subdirectories](#policy-files-in-subdirectories):

```yaml theme={null}
# in .claude/approvals.yml, under rules
  - purpose: "Earlier approvals stop counting when a push adds a change to these files."
    paths: ["**/.claude/**", "REVIEW.md", "**/CODEOWNERS", "**/.gitmodules", "**/.gitattributes"]
    nested: inherit
    verdict: { claude: comments, seats: 1 }
```

Because you set `claude: comments`, Claude also [withholds its approval](#when-claude-approves-a-change-to-a-protected-file) from every pull request that changes one of those files. The author alone can meet `seats: 1` unless you [exclude authors](#whether-a-pull-request’s-author-counts) in this rule.

> [!WARNING]
>
> If you have an [organization policy](#organization-policy), add the rule to that policy instead, with `nested: inherit` and `org:` patterns such as `"org:*/REVIEW.md"`. If you add the rule to a repository's policy file, it [can replace a stricter organization rule](#organization-rules-and-repository-rules).

The rule works once you [enforce the policy](/docs/en/approvals-setup#enforce-your-policy-and-require-claude-approvals) that contains it.

### When Claude approves a change to a protected file

Claude approves a pull request that changes a protected file only if a rule applies to that file and every rule that applies says `approves`. A rule on `"**"` can count. Claude doesn't approve a pull request that changes a `.gitattributes` file, a symlink, or a submodule pointer, whatever the rules say.

## Organization policy

To apply the same rules across your GitHub organization, put them in an organization policy, a policy file that you keep in one config repository:

1. Create a repository named `claude-config`, and install the [Claude GitHub App](/docs/en/approvals-setup#prerequisites) on all of your organization's repositories. The rules apply only in repositories that have the App installed.

2. Protect the default branch of `claude-config`. Anyone who can push there can change the rules for your other repositories.

3. In `claude-config`, write your rules in `.claude/approvals.yml`. Start each `paths` pattern with `org:` and a repository name or wildcard, as in `"org:*/src/**"`, or `"!org:*/docs/**"` to exclude files.

   If an organization rule uses Code Review or a custom classifier, [you can be billed for runs](/docs/en/approvals-setup#what-approvals-costs) in every repository that the rule matches, even in observe mode.

4. If the rules use a custom classifier, [save it in `claude-config`](#share-locals-and-classifiers-across-repositories). The organization policy can reference it as `repo/<name>`. Your other repositories reference it as `org/<name>`.

5. Merge `.claude/approvals.yml` into the default branch of `claude-config`. Organization policies are on by default, so if the file is invalid, the **Claude Approvals** check fails in your other repositories too, even in observe mode.

These patterns show how to match repositories and their files:

| Pattern | Matches |
| :- | :- |
| `"org:**"` | Every file of every repository |
| `"org:web-*/src/**"` | The top-level `src` folder of repositories whose names start with `web-` |
| `"org:**/.claude/**"` | A `.claude` folder at any depth, in every repository |
| `"!org:sandbox/**"` | Excludes the `sandbox` repository from this rule |
| `"src/**"` | The `src` folder of the config repository alone |

This example asks for two people by default, and for someone from `acme/security` on a change to `REVIEW.md` or under `.claude/`:

```yaml theme={null}
# .claude/approvals.yml, in claude-config
version: 1
mode: observe  # Remove this line to begin enforcement
rules:
  - purpose: "By default, a change takes two people."
    paths: ["org:**", "!org:sandbox/**"]
    verdict: { claude: comments, seats: 2 }
  - purpose: "A change to the review rules takes someone from security."
    paths: ["org:**/.claude/**", "org:**/REVIEW.md", "!org:sandbox/**"]
    nested: inherit
    verdict: { claude: comments, seats: [{ count: 1, from: [acme/security, "!pr/authors"] }] }
```

After you merge `.claude/approvals.yml`, test the rules and then enforce them:

1. In a repository with no policy file, open a pull request that changes a file the rules match, and look for the **Claude Approvals** check.
2. In `claude-config`, delete the `mode: observe` line if the file has one.
3. [Require the check](/docs/en/approvals-setup#enforce-your-policy-and-require-claude-approvals) in each repository that the rules match.

### Organization rules and repository rules

The organization policy is the parent of each repository's root policy file, so `nested` works as it does in [any parent policy file](#policy-files-in-subdirectories).

To choose which rules win, set `nested` on the organization's rule:

| `nested` | Result |
| :- | :- |
| `overwrite`, the default | If a repository's own rule with a `verdict` applies to a file, Approvals uses that rule, stricter or looser, in place of the organization's rule |
| `inherit` | A pull request has to meet both the organization's rule and the repository's rules |
| `bypass` | If the organization's rule has a `verdict` and applies to a file, it bypasses the repository's rules for that file, including stricter ones and ones marked `inherit`. It also bypasses the organization's `overwrite` rules |

### Share locals and classifiers across repositories

To use a local or a classifier in several repositories' policy files, merge it into the config repository first:

* **[Locals](#locals-and-use)**: define the local in the organization's policy file, then write `"@name"` in a repository's policy file
* **[Custom classifiers](/docs/en/approvals-classifiers#add-a-custom-classifier)**: save the classifier in the config repository's `.claude/classifiers/<name>/` folder, then write `org/<name>` in another repository's policy file

Before you delete a shared local or classifier, remove references to it, or Approvals refuses those policy files.

### Change or turn off an organization policy

You can use another config repository for your [organization policy](#organization-policy) or turn the policy off.

> [!NOTE]
>
> Before an [Owner](/docs/en/server-managed-settings#access-control) of your Claude organization can pick another config repository for a github.com organization, they must [connect their GitHub account in the browser](/docs/en/web-quickstart#connect-github). Their GitHub account must be a member of the GitHub organization that the policy applies to. If a different github.com organization owns the new config repository, the account must be a member of both GitHub organizations.

To change the config repository or turn off the organization policy, follow these steps:

1. In your repositories' policy files, remove each `"@name"` and `org/<name>` reference to the current config repository, unless you're moving to one that defines the same name.
2. In each repository that will be left with no rules, [check how GitHub treats stale approvals and stop requiring the **Claude Approvals** check](/docs/en/approvals-setup#turn-off-approvals).
3. With an [Owner role](/docs/en/server-managed-settings#access-control) or the [Claude Ship Admin permission](/docs/en/claude-ship#delegate-claude-ship-administration), go to [**Organization settings > Claude Ship**](https://claude.ai/admin-settings/claude-ship) and click **Edit** on the GitHub organization's row. Turn off **Organization policy**, or have an Owner pick another **Config repository**.
4. In each repository left with no rules, dismiss Claude's approving reviews on open pull requests.

While the **Organization policy** switch is off, a **Claude Approvals** check that's required on the default branch normally ends neutral in a repository that has no policy file. GitHub counts that as passing.

The organization's rules also stop applying if you delete its policy file or remove the Claude GitHub App from the config repository. Complete steps 1 and 2 before you do either, and step 4 afterward.

### Name people on more than one GitHub host

To name people in a policy file shared across GitHub hosts, list each login and team once per host. Prefix the name with `github:` for github.com, or with the hostname for another host, as in `[github:acme/security, acme.ghe.com:corp/security]`. For bots other than `bot:claude` and `bot:github-actions`, put the host first, as in `github:bot:renovate`. On a single host, write names with no prefix.

## Policy file size and count limits

Keep each file within these limits, or Approvals refuses it:

| What | Limit |
| :- | :- |
| One policy file | 448 KiB |
| Rules in a file | 512 |
| Locals in a file | 512 |
| Patterns in a rule, not counting `"!"` items | 256 |
| Overrides | 16 in a rule, 128 in a file |
| Entries in any list | 1,024 |
| `purpose` | 1,000 characters |
| A condition | 4,096 characters, eight levels of parentheses |
| `seats` as a number, or a set's `count` | 16 |
| Sets in one `seats` | 8 |
| Sets under `resolution` | 16 |
| Teams in one list, or in all the sets of one `seats` | 10 |
| Names under one `use` | 8 |
| Custom classifiers that a file names | 16 |
| Different classifier runs that a file asks for | 32 |

## Pull request size limits

Approvals can evaluate a pull request with thousands of changed files, but a [classifier's](/docs/en/approvals-classifiers) result can then be [`incomplete`](/docs/en/approvals-classifiers#what-a-rule-sees-when-a-classifier-run-gives-no-answer). To get an answer from the classifier, split the pull request.

Under an enforced policy, GitHub lists the **Claude Approvals** check as **Action required** on a pull request with too many changed files or commits:

* **Changed files**: too many for Approvals to list. The check's title reads **Change too large to evaluate**. Split the pull request.
* **Commits**: more than 250, where a set excludes authors with `"!pr/authors"`. The title reads **Too many commits to tell who wrote it**. Have an author squash it to 250 commits or fewer and force-push.

Limit each pull request to 64 policy files totaling at most 1 MiB, counting those in its changed files' directories and all parent directories, except the root policy file.

Past either limit, the check can show **Action required** with **Too many policy files apply; split the change** or **Policy files too large; split the change**. Split the pull request by directory, or reduce the number or size of those policy files.

## Related resources

* [Set up Claude Approvals](/docs/en/approvals-setup): turn on observe mode, enforce the policy, and require the **Claude Approvals** check
* [Troubleshoot Claude Approvals](/docs/en/approvals-troubleshooting): fix a policy file that the check refuses
* [Claude Approvals classifiers](/docs/en/approvals-classifiers): the classifiers that a condition can read, and how to define your own