# Work with Claude Approvals on a pull request
Source: https://code.claude.com/docs/en/approvals-pull-requests

Find what a Claude Approvals check title means and what to do next, use the comment commands, and handle pull requests from Claude and from forks

[Claude Approvals](/docs/en/approvals) adds a check named **Claude Approvals** to the pull requests that it evaluates. The check reports who still has to approve the pull request, following a [policy file](/docs/en/approvals-policy) in the repository. On branches that require the check, GitHub can block the merge until it passes.

If your pull request has no check, for example because it's a draft, see [No Claude Approvals check appeared](/docs/en/approvals-troubleshooting#no-claude-approvals-check-appeared).

## Get your pull request through Claude Approvals

Approvals evaluates your pull request after events such as a push or an approval. It reports the result in two places on the pull request:

* **The Claude Approvals check**: in the list of checks at the bottom of the **Conversation** tab. The text beside its name, called its title, gives the approval status, such as **Waiting on human review from any person (1/2)**
* **Claude's comment**: in the conversation, with the reasons for the result. Approvals edits the same comment as the result changes, so it stays where it first appeared

To get to a passing check:

1. **Read the approval status**: the check's title says where your pull request stands, for example who still has to approve
2. **Do what the status calls for**: [find the title](#find-your-approval-status-and-what-to-do-next) to see what that is. For example, ask someone with write access to approve, fix the findings that Code Review posted, or wait for a review to finish
3. **Read the status again**: the title can change at the next evaluation, such as when someone approves or you push. After a push that changes the diff, [earlier approvals can stop counting](/docs/en/approvals-policy#earlier-approvals-after-a-new-push)
4. **Merge**: once the check passes, merge as your repository's GitHub rules allow. Where the policy allows it, Claude can also post an approving review

## Find your approval status and what to do next

The **Claude Approvals** check gives your pull request's approval status in its title, the text beside its name in the list of checks. Find your check's title in these tables to see what it means and what to do next.

For any other title, open the **Claude Approvals** check's summary, which gives the cause and the next step. To find who maintains the policy file, `.claude/approvals.yml`, see who last changed it on the default branch.

### Approvals waits for people

With these titles, Approvals is waiting for a person. Outside observe mode, GitHub lists the **Claude Approvals** check among its pending checks, marked **Action required**.

| Title | What to do |
| :- | :- |
| **Waiting on human review from any person (1/2)** | Ask someone with write access to approve. The numbers are the approvals counted so far and the approvals that the policy asks for, and the author usually [counts as one](/docs/en/approvals-policy#whether-a-pull-request’s-author-counts) already. The title can omit "from any person", or name the people or the team that a rule asks for. If the title names people or a team without "any person", the numbers count only their approvals |
| **Claude's approval still stands; dismiss it** | [Dismiss Claude's review](https://docs.github.com/en/pull-requests/collaborating-with-pull-requests/reviewing-changes-in-pull-requests/dismissing-a-pull-request-review), or ask someone who may dismiss reviews on the branch. GitHub didn't let Approvals dismiss it |

To see **Claude's approval still stands; dismiss it** less often, ask a repository admin to turn on [**Dismiss stale pull request approvals when new commits are pushed**](/docs/en/approvals-github-rules#required-reviews-and-codeowners). GitHub then dismisses everyone's earlier approvals on most pushes, so reviewers may have to [approve again](/docs/en/approvals-policy#earlier-approvals-after-a-new-push).

### Approvals waits for Code Review or a classifier

With these titles, Approvals needs an answer from [Code Review](/docs/en/code-review-pull-requests) or a [classifier](/docs/en/approvals-classifiers):

| Title | What to do |
| :- | :- |
| **Waiting for Code Review**, **Waiting for repo/change_risk**, **Waiting for classifiers** | Wait for the result |
| **A classifier had no result**, **A classifier has not run**, or a name in place of "A classifier", as in **repo/change_risk has not run** | [Rerun the Claude Approvals check](#comment-commands-for-approvals). See [what a rule sees without an answer](/docs/en/approvals-classifiers#what-a-rule-sees-when-a-classifier-run-gives-no-answer) |

### A rule or a policy file keeps Approvals from passing

With these titles, a rule holds the pull request or the policy needs a fix:

| Title | What to do |
| :- | :- |
| **Held by Code Review's findings** | Fix the findings that Code Review posted on the pull request, then push. If the policy's [`findings`](/docs/en/approvals-policy#findings) list names you, you can resolve the findings' threads. If the **Claude Approvals** check is still held after you resolve them, push a fix |
| **Held by** and a rule's purpose in quotes, **Held by a policy rule** | Ask whoever maintains the policy file what the rule in the check's summary needs, then push a fix |
| **No rule applies to** and a file's name in quotes, **No rule applies to a changed file** | Ask whoever maintains the policy file for a rule with no `if` that covers the file. Rerun the check once that rule merges |
| **This change breaks a policy file**, **Default branch policy file cannot be used** | [Fix the policy file](/docs/en/approvals-troubleshooting#fix-a-policy-file-that-approvals-refuses) |

A failed Code Review from an earlier commit can still hold the check after you push a fix. If no new review starts, post a new comment with only [`@claude review`](/docs/en/code-review-pull-requests#comment-commands), which takes write access.

### Approvals passed or nothing ran

With these titles, Approvals passed or didn't evaluate the pull request:

| Title | What to do |
| :- | :- |
| **Passed; no approval from Claude** | If GitHub requires an approval, ask a person |
| **Nothing ran, not blocking: no file is covered** | If someone should review the files that the pull request changes, ask whoever maintains the [policy file](/docs/en/approvals-policy) to cover them |
| **Observe mode ended: not evaluated yet** | Push a commit or [rerun the Claude Approvals check](#comment-commands-for-approvals). If it passes, a pull request with auto-merge on can merge at once |

If you see **Passed; no approval from Claude**, check for causes such as these:

* A rule says `claude: comments`
* A changed file has no rule, or is a [symlink, submodule pointer, or `.gitattributes` file](/docs/en/approvals-policy#protected-files)
* `claude[bot]` opened the pull request, unless the [Claude Approvals GitHub App](#pull-requests-that-claude-opens) is installed and linked

## Approvals in observe mode

In observe mode, the **Claude Approvals** check ends neutral, which GitHub counts as passing, with a title that starts **(observe mode)**.

The check can wait, fail, be withheld, or be missing in cases such as these:

| Case | What the check does |
| :- | :- |
| The pull request changes a policy or classifier file | It can wait for one person, who can be the author. It fails if the change breaks one of those files |
| The default branch's policy file can't be used | It fails until you [fix the policy file](/docs/en/approvals-troubleshooting#fix-a-policy-file-that-approvals-refuses) |
| The title says Withheld | Approvals holds back a passing check, for example because another open pull request has the same latest commit. Read the check's summary for what clears it |
| The pull request targets another branch than the default | No check appears, unless the pull request changes a policy or classifier file |

## Comment commands for Approvals

To use a command, post it as a new comment on the pull request. You need write access to the repository. A 😕 reaction on your comment means that the command wasn't carried out in full.

| Command | What it does |
| :- | :- |
| `@claude approvals rerun` | Evaluates the latest commit again. Classifiers can run again, and are billed. Put it alone on the comment's first line. On a fork's pull request, [read the change first, then add the latest commit's full SHA and make that the comment's only text](#pull-requests-from-forks-and-outside-contributors) |
| `@claude approvals rerun <classifier>` | Can [rerun one classifier](#rerun-one-classifier). Each run is billed |
| `@claude approve` | Can count as your approval of the latest commit, for the **Claude Approvals** check. To name a commit, add its full SHA, which a pull request from a fork requires. Make it the comment's only text |
| `@claude approvals resolve <ids>` | Can close the findings with those IDs, if the policy's [`findings`](/docs/en/approvals-policy#findings) list names you. Put it alone on the first line, with one to eight finding IDs such as `f-1a2b3c4d` |

Approvals can also act on `@claude approvals rerun` from a GitHub App's bot account. That comment starts an evaluation, where classifiers can run and are billed, and doesn't vouch for a [fork's commit](#pull-requests-from-forks-and-outside-contributors).

Comment `@claude approve` on your own pull request when the check's summary says that you [don't count as an approval](/docs/en/approvals-policy#whether-a-pull-request’s-author-counts). To withdraw that approval, edit or delete each of your `@claude approve` comments. Approvals doesn't count an edited comment as an approval, so to approve again, post a new comment.

### Rerun one classifier

You can rerun [Code Review](/docs/en/code-review) or a [custom classifier](/docs/en/approvals-classifiers) that your policy uses. Comment `@claude approvals rerun <classifier>` on a non-draft pull request outside [observe mode](#approvals-in-observe-mode). On a fork's pull request, [vouch for the latest commit first](#pull-requests-from-forks-and-outside-contributors). Put the command alone on the comment's first line, as in these examples:

* **Code Review**: `@claude approvals rerun claude/code_review`
* **A custom classifier**: `@claude approvals rerun repo/change_risk`

One comment can start more than one run, such as when `.claude/classifiers/` folders in several subdirectories each define the classifier that you name. Each run is billed. The classifier's earlier answer can count until the new one arrives, so a pull request with a passing **Claude Approvals** check can merge before the rerun finishes.

After [three answers on the same diff](/docs/en/approvals-classifiers#when-a-classifier-runs), a custom classifier normally repeats its last answer when you rerun it. To let it run again, push a commit that changes the diff.

## Pull requests from Claude, forks, and outside contributors

Before Claude can approve a pull request that `claude[bot]` opened, you need a second GitHub App. A pull request from a fork, or from a person without write access, can need a maintainer.

### Pull requests that Claude opens

Until you add a second GitHub App, the **Claude Approvals** check on a pull request that `claude[bot]` opened can pass with the title **Passed; no approval from Claude**.

To get Claude's approval on those pull requests, add a second app:

1. **Install it**: ask an owner of your GitHub organization to install the [Claude Approvals GitHub App](https://github.com/apps/claude-approvals/installations/new) on the repository.
2. **Link it**: ask an Owner or [Claude Ship admin](/docs/en/claude-ship#delegate-claude-ship-administration) who also owns the GitHub organization to [link the app to your Claude organization](https://claude.ai/settings/claude-approvals/github/finish). If they can't link it, contact [Anthropic support](https://support.claude.com).

Then [rerun the check](#comment-commands-for-approvals) on an open pull request that `claude[bot]` opened. Leave the required check's source as it is, because the [Claude GitHub App](https://github.com/apps/claude) still reports the check.

### Pull requests from forks and outside contributors

On a fork's pull request, Approvals can wait for a maintainer, meaning someone with write access:

* **Until a maintainer vouches for a commit**: no classifier's answer counts, including Code Review's. For rules that use a classifier, the **Claude Approvals** check's title can read **No classifier result counts on this commit**.
* **To vouch for a commit**: outside observe mode, if you have write access, read the change. Then comment `@claude approvals rerun` followed by the latest commit's full SHA, as the comment's only text. Classifiers can then run for that commit. If you omit the SHA, the command can cover the commit that was latest when you commented.
* **A pass waits for a maintainer**: this applies outside observe mode, if a rule covers a changed file. On a fork's pull request, or one opened by a person without write access, the check can pass only after a maintainer other than the opener approves, separately from vouching
* **A rule with `"!pr/authors"`**: a maintainer who isn't a [known author](/docs/en/approvals-policy#whether-a-pull-request’s-author-counts) can approve to fill a seat that excludes authors. If the check's title reads **Cannot tell who wrote this change**, follow the steps in the check's summary

## Related resources

* [Claude Approvals](/docs/en/approvals): what a policy is and what it affects
* [Troubleshoot Claude Approvals](/docs/en/approvals-troubleshooting): when no check appears, or the check doesn't pass
* [Claude Approvals policy file reference](/docs/en/approvals-policy): the keys that a check's summary names