# Set up Claude Approvals
Source: https://code.claude.com/docs/en/approvals-setup

Turn on Claude Approvals in a GitHub repository: start in observe mode, enforce the policy, require the check, limit what it spends, and turn it off

[Claude Approvals](/docs/en/approvals) is a check on GitHub pull requests that reports who still has to approve. To turn it on in a repository, commit a [policy file](/docs/en/approvals-policy) at `.claude/approvals.yml` in the repository's root, on its default branch. Once the file is on the default branch, Approvals can start [billing](#what-approvals-costs).

## Prerequisites

To set up and enforce Approvals, you need:

* A Claude organization that [qualifies](/docs/en/approvals#availability), with [usage credits](https://support.claude.com/en/articles/12429409-extra-usage-for-paid-claude-plans) to pay for the model runs that a policy starts
* The [Claude GitHub App](https://github.com/apps/claude), installed on the repository and [linked to your Claude organization](/docs/en/admin-setup#connected-github-accounts)
* Permission to merge into the default branch
* Admin access to the repository on GitHub, to require the **Claude Approvals** check. A private repository also needs a [paid GitHub plan](https://docs.github.com/en/get-started/learning-about-github/githubs-plans)
* Two people with write access, before you enforce either policy on this page. Both policies require two people on a change under `.claude/`, which includes the policy file

## Plan your first policy

In a [policy file](/docs/en/approvals-policy), you set who has to approve a pull request. For your first one, decide whether Claude can approve, then copy the starter policy that matches:

* **[Let Claude approve when Code Review passes](#let-claude-approve-when-code-review-passes)**: a pull request that passes Claude's review usually needs only its author
* **[Keep two people on each change](#keep-two-people-on-each-change)**: a pull request usually needs one person besides the author, and Claude only comments

Both policies start in observe mode, where the **Claude Approvals** check shows what the policy would decide and [normally counts as passing](/docs/en/approvals-pull-requests#approvals-in-observe-mode).

Both also name `claude/code_review`. Keep it in a rule that matches the files you want reviewed, so that [automatic Code Reviews continue](/docs/en/approvals#keep-automatic-code-reviews) in observe mode and once you enforce.

> [!TIP]
>
> To have Claude write or change a policy file for you, type [`/claude-approvals`](/docs/en/commands) at the Claude Code prompt in your repository, followed by what you want. Requires Claude Code v2.1.331 or later and [feature-flag fetching](/docs/en/env-vars#features-that-need-feature-flag-fetching).

### Let Claude approve when Code Review passes

Once you enforce this starter policy, a pull request that passes Claude's review usually needs only its author, except for changes under `.claude/`. Other pull requests usually need one person [besides the author](/docs/en/approvals-policy#whether-a-pull-request’s-author-counts).

In this policy, the first rule asks for two people on a change. Its `override` lowers that to one and lets Claude approve when `claude/code_review` reads `pass`. The second rule asks for two people on a change under `.claude/`:

```yaml theme={null}
# .claude/approvals.yml
version: 1
mode: observe
rules:
  - purpose: "A change takes two people. When Claude's review passes, one is enough and Claude approves."
    paths: ["**"]
    verdict: { claude: comments, seats: 2 }
    override:
      - { if: "claude/code_review = pass", verdict: { claude: approves, seats: 1 } }
  - purpose: "A change in a .claude folder takes two people."
    paths: ["**/.claude/**"]
    nested: inherit
    verdict: { claude: comments, seats: 2 }
```

This policy can start a billed Code Review at each push, and observe mode is billed. If your [Code Review settings](/docs/en/code-review-setup#set-when-reviews-run) ask for fewer reviews, the policy adds to them.

### Keep two people on each change

Use this starter policy to ask for two people on each change. Once you enforce it, a pull request usually needs one person besides the author, and Claude only comments.

In this policy, the first rule lists `claude/code_review` under [`advisory`](/docs/en/approvals-policy#advisory), so pull requests can get a [billed Code Review](#what-approvals-costs):

```yaml theme={null}
# .claude/approvals.yml
version: 1
mode: observe
rules:
  - purpose: "A change takes two people."
    paths: ["**"]
    verdict: { claude: comments, seats: 2 }
    advisory: [claude/code_review]
  - purpose: "A change in a .claude folder takes two people."
    paths: ["**/.claude/**"]
    nested: inherit
    verdict: { claude: comments, seats: 2 }
```

## Turn on Approvals in observe mode

Add your policy file in a pull request of its own, then open a second pull request to see the **Claude Approvals** check:

**1. Add the policy file**

In a pull request of its own, from a branch in the repository, add the policy at `.claude/approvals.yml` in the repository's root.

**2. Merge the pull request**

Merge when Claude comments that it "found the policy file in this change valid". If the file is invalid, a failed check titled **This change breaks a policy file** appears. [Fix it](/docs/en/approvals-troubleshooting#fix-a-policy-file-that-approvals-refuses) in this pull request.

**3. Open another pull request**

Open a non-draft pull request into the default branch. A **Claude Approvals** check appears with a title that starts **(observe mode)**.

If nothing appears, see [No Claude Approvals check appeared](/docs/en/approvals-troubleshooting#no-claude-approvals-check-appeared).

## Enforce your policy and require Claude Approvals

Enforce the policy once the **Claude Approvals** check titles that you see in observe mode match what your reviewers decide. From then on, the check can block a merge, and [Claude can approve](/docs/en/approvals-github-rules#merges-without-human-review) where the policy allows it.

### Decide which files and branches to protect

Before you [switch your policy from observe mode to enforcement](#switch-from-observe-mode-to-enforcement), decide which files need a person, which branches the check gates, and when to change GitHub's required approvals:

* **Files**: decide which ones need a person's approval whatever Claude finds, then copy [this rule](/docs/en/approvals-github-rules#ask-for-a-person-who-isn’t-an-author) and narrow its `paths` list
* **Branches**: an enforced policy also covers pull requests into branches other than the default branch, so list each branch whose merges the **Claude Approvals** check should gate. On those branches, a pull request with no covered file gets no check, so a required check waits
* **GitHub's required approvals**: [change the number of approvals that GitHub requires](/docs/en/approvals-github-rules#required-reviews-and-codeowners) only after the last step of the switch

### Switch from observe mode to enforcement

A policy file's [`mode`](/docs/en/approvals-policy#top-level-keys) key is one of these:

* **`observe`**: the **Claude Approvals** check shows what the policy would decide, Claude doesn't approve, and the check [normally counts as passing](/docs/en/approvals-pull-requests#approvals-in-observe-mode)
* **`enforce`**: the check can block a merge, and Claude can approve where the policy allows it. This is the default, so a policy file with no `mode` line is enforced

To enforce your policy, follow these steps. After the first step, an open pull request can keep a check that GitHub counts as passing until you rerun Approvals on it. Keep open pull requests out of the merge queue until you have rerun Approvals on them in step 2.

**1. Delete the mode: observe line**

Delete `mode: observe` and merge that change.

**2. Rerun Approvals on open pull requests**

Five minutes after the merge, comment `@claude approvals rerun` on each one whose check title starts with **(observe mode)** or **Observe mode ended**. On a pull request from a fork, [read the change first and add the latest commit's full SHA](/docs/en/approvals-pull-requests#pull-requests-from-forks-and-outside-contributors).

**3. Require Claude Approvals in GitHub**

Require the check only in a repository whose default branch has a [root policy file](/docs/en/approvals-policy#where-to-put-a-policy-file), or that a rule in your [organization policy](/docs/en/approvals-policy#organization-policy) matches. In other repositories, a required check can block merges.

For the default branch and each branch you listed, [require status checks to pass](https://docs.github.com/en/repositories/configuring-branches-and-merges-in-your-repository/managing-protected-branches/about-protected-branches#require-status-checks-before-merging) and add **Claude Approvals**. As its source, select the Claude app that reported it.

**4. Confirm that Approvals blocks a merge**

Open a pull request that changes a file under `.claude/`. When the check finishes, the title reads **Waiting on human review from any person (1/2)**, and GitHub's merge box lists the check as required.

Approvals later evaluates some of the pull requests that you didn't rerun, which can start [billed runs](#what-approvals-costs).

### Set the source that GitHub accepts for Claude Approvals

Set the required check's source to the Claude app. If you allow **any source**, GitHub accepts a check named **Claude Approvals** from elsewhere. To set the source through GitHub's API, put the Claude app's ID, `1236702`, in `integration_id` in a ruleset or `app_id` in a branch protection rule.

## Control what Approvals spends

Approvals bills your organization's usage credits for the model runs that a policy starts, and observe mode is billed. Billing can start, and [continues, while usage credits are turned off](/docs/en/claude-ship#how-each-claude-ship-agent-is-billed). To keep any policy file from starting billing, an Owner or [Claude Ship admin](/docs/en/claude-ship#delegate-claude-ship-administration) can [turn off Approvals](#turn-off-approvals) for the whole organization.

You can stop the billed runs that a policy starts in the following ways:

* **Remove the classifiers**: take `claude/code_review` and any other [classifiers](/docs/en/approvals-classifiers) out of your policy files. That can change who has to approve, and normally also [stops automatic Code Reviews](/docs/en/approvals#keep-automatic-code-reviews).
* **Delete the policy files or turn off Approvals**: follow the order in [Turn off Approvals](#turn-off-approvals), for a repository or your organization. Code Review then runs by [its own settings](/docs/en/code-review-setup#set-when-reviews-run), and those reviews are billed.

### What Approvals costs

If you name `claude/code_review` in an `if` condition or under [`advisory`](/docs/en/approvals-policy#advisory), you can be [billed for a Code Review](/docs/en/code-review-costs) when a pull request opens and at each push.

A rule can also read other [classifiers](/docs/en/approvals-classifiers). For `claude/diff` and custom classifiers, each [run that calls a model](/docs/en/approvals-classifiers#what-a-classifier-run-costs) is billed. To limit each run of a custom classifier, set its [`budget`](/docs/en/approvals-classifiers#budget) key.

### Limit what a policy costs

To cap what your organization pays for the Code Reviews and classifier runs that a policy starts, set a spend limit. Set any of these limits at [**Organization settings > Usage**](https://claude.ai/admin-settings/usage), which takes an Owner role:

* **Your organization's spend limit for usage credits**: covers Approvals
* **Code Review's spend limit**: covers a policy's reviews together with Code Review's other reviews. Under **Services**, open the **Claude Code Review** row's menu and select **Edit spend limit**
* **Classifier runs' spend limit**: under **Services**, open the Approvals row's menu and select **Edit spend limit**. The row has no limit when it appears

On that page, the **Claude Code Review** row under **Services** can start without a limit:

* **The row shows a dash where the limit goes**: a monthly limit is set for you when a policy's first billed review starts. Change it once the amount shows
* **Code Review was turned on before your policy**: the row has no limit until you set one

If a reseller bills your organization, ask your reseller for a limit.

When Code Review reaches its limit [for your organization](/docs/en/code-review-costs#limit-your-spend) or [for a repository](/docs/en/code-review-costs#set-a-monthly-spend-limit-for-a-repository), a check that needs Claude's review can stop passing. Raise the limit or wait for it to reset.

## Turn off Approvals

You can turn off Approvals for one repository, for a GitHub organization, or for your whole Claude organization.

> [!WARNING]
>
> Suspend or uninstall the Claude GitHub App, or unlink your GitHub organization, only after you turn off Approvals. If you take any of those steps first, a required **Claude Approvals** check can block merges. GitHub can also continue to count Claude's approving reviews that are left on open pull requests.

Follow this order:

1. **Check how GitHub treats stale approvals**: where GitHub requires approvals, turn on [**Dismiss stale pull request approvals when new commits are pushed**](/docs/en/approvals-github-rules#required-reviews-and-codeowners). Otherwise, GitHub can continue to count Claude's approving review after a new push, until you dismiss the review in the last step.
2. **Stop requiring the check**: in GitHub, remove **Claude Approvals** from the required checks of each branch protection rule and ruleset.
3. **Turn Approvals off**: [choose how](#ways-to-turn-off-approvals), by the scope that you want.
4. **Dismiss Claude's reviews**: on open pull requests that Claude approved, dismiss that review in GitHub.

To keep Approvals on and stop the check from blocking, first stop requiring it on branches other than the default branch. Then put `mode: observe` in every policy file in the repository. If you have an [organization policy](/docs/en/approvals-policy#organization-policy), exclude the repository from it: in the policy's config repository, add `"!org:<repository>/**"` to the `paths` of every organization rule. The check then [normally stops blocking](/docs/en/approvals-pull-requests#approvals-in-observe-mode), and classifiers still run and bill.

### Ways to turn off Approvals

The following table shows how to turn off Approvals for a repository or an organization:

| Scope | How to turn off Approvals |
| :- | :- |
| One repository, without an Owner or Claude Ship admin | Delete every policy file from the default branch. If you have an [organization policy](/docs/en/approvals-policy#organization-policy), also add `"!org:<repository>/**"` to the `paths` of each of its rules, in its config repository |
| A GitHub organization, or a repository whose **Edit** dialog shows **Claude Approvals** | With an [Owner role](/docs/en/server-managed-settings#access-control) or the [Claude Ship Admin permission](/docs/en/claude-ship#delegate-claude-ship-administration), go to [**Organization settings > Claude Ship**](https://claude.ai/admin-settings/claude-ship), click **Edit** on its row, and turn off **Claude Approvals** |
| The whole Claude organization | With an Owner role or the Claude Ship Admin permission, go to [**Organization settings > Claude Ship**](https://claude.ai/admin-settings/claude-ship) and click **Block globally** in the **Approve** row. To turn it back on, click **Allow policy files** in the same row |

After you turn off Approvals for the whole Claude organization, it stays off when a policy file merges later. If you're turning off Code Review too, turn off Approvals first, because a policy can start billed reviews where Code Review is off.

## Related resources

* [Claude Approvals policy file reference](/docs/en/approvals-policy): keys and an example policy
* [Approvals and your GitHub rules](/docs/en/approvals-github-rules): what can merge without a person, and who can change the policy
* [Troubleshoot Claude Approvals](/docs/en/approvals-troubleshooting): when no check appears, or the check refuses a policy file