# Troubleshoot Claude Approvals
Source: https://code.claude.com/docs/en/approvals-troubleshooting

Fix a Claude Approvals check that didn't appear or doesn't pass, a policy file that Approvals refuses, and a classifier that gives no answer

[Claude Approvals](/docs/en/approvals) is a check on GitHub pull requests that reports who still has to approve. Start here when the check didn't appear or doesn't pass, when Approvals refuses a policy file, or when a classifier gives no answer.

If the **Claude Approvals** check on your pull request has a title that isn't covered here, see [Find your approval status and what to do next](/docs/en/approvals-pull-requests#find-your-approval-status-and-what-to-do-next).

## No Claude Approvals check appeared

When [Claude Approvals](/docs/en/approvals) can't run, it can post nothing at all.

### Check your pull request and policy file

Start with the causes that you can check yourself:

| Cause | What to do |
| :- | :- |
| The pull request is a draft | Mark it ready for review |
| The [policy file](/docs/en/approvals-policy#where-to-put-a-policy-file) isn't where Approvals looks | Put it at `.claude/approvals.yml` in the repository's root, on the default branch, with `version: 1` |
| Nothing has happened since the file merged | Push a commit to the pull request |
| The policy is in observe mode, and the pull request targets a branch other than the default branch | Expect no check, unless the pull request changes a policy or classifier file |
| The policy is enforced, and no rule covers any file that the pull request changes | See [what happens when no rule covers a file](/docs/en/approvals-policy#how-rules-combine-into-one-verdict) |

### Claude left a comment and no Approvals check

The following table gives the next step for comments Claude posts on your pull request when the **Claude Approvals** check is missing:

| Comment says | What to do |
| :- | :- |
| Approvals "did not run on this change" | Do what the comment says. One cause is a pull request that moves a file into or out of the paths that the policy's rules cover. Make that move in two pull requests, one that adds the file under its new name and one that removes the old one |
| "More than one Claude organization is connected to this GitHub account" | Ask an Owner or [Claude Ship admin](/docs/en/claude-ship#delegate-claude-ship-administration) of the Claude organization that should run Approvals to click **Connect** next to the repository's GitHub organization on [**Organization settings > Claude Ship**](https://claude.ai/admin-settings/claude-ship). Then push a commit |

### Ask an Owner or Claude Ship admin to check your Claude organization

Ask an Owner or Claude Ship admin to check each of these for your Claude organization:

| What to check | Where |
| :- | :- |
| Whether the organization qualifies | [Availability](/docs/en/approvals#availability) |
| Whether the [Claude GitHub App](https://github.com/apps/claude) can access the repository and is linked | [**Organization settings > Git providers**](https://claude.ai/admin-settings/source-control) |
| Whether Approvals is turned off here | The **Approvals** column and the **Approve** row on [**Organization settings > Claude Ship**](https://claude.ai/admin-settings/claude-ship) |

### Check for a GitHub IP allow list

GitHub refuses Approvals' requests from an address that isn't on an organization's IP allow list, which can leave no check or comment.

Ask an owner of the repository's GitHub organization or enterprise whether it restricts access by IP address. If it does, ask the owner to allow all of Anthropic's outbound addresses, as [GitHub allow lists and firewalls](/docs/en/network-config#github-allow-lists-and-firewalls) describes. Once the addresses are allowed, push a commit to your pull request.

## Approvals doesn't pass after you resolve a review thread

If the **Claude Approvals** check doesn't pass after you resolve a review thread, check whether your policy's [`findings`](/docs/en/approvals-policy#findings) list names you. To close the finding, push a fix, or ask someone on the list to resolve the thread.

To add or change the list, edit the [`findings` key](/docs/en/approvals-policy#findings) and merge the change. Five minutes after the merge, reopen the thread if it's still resolved, and have someone on the list resolve it. If the check still doesn't pass, push a fix.

## Approvals passed and GitHub still blocks merging

Read the rule that GitHub's merge box names. If it asks for a review, GitHub's branch rules require one that the policy doesn't, so have someone other than the author approve in a GitHub review. For what GitHub counts, see [Required reviews and CODEOWNERS](/docs/en/approvals-github-rules#required-reviews-and-codeowners).

## Fix a policy file that Approvals refuses

If the **Claude Approvals** check's summary names your organization's policy file, fix that file in the [config repository](/docs/en/approvals-policy#organization-policy).

This table lists **Claude Approvals** check titles for a refused policy file, and which copy to fix:

| Title | Copy at fault | Messages | What to do |
| :- | :- | :- | :- |
| **This change breaks a policy file** | The pull request's own | **Policy files in this change**, in the check's summary | Fix it in this pull request |
| **Default branch policy file cannot be used**, **Default branch policy file must be version 1**, **Default branch policy file is too large** | The root policy file on the default branch | The check's summary | Fix it in a new pull request from a branch of this repository. Its **Policy files in this change** shows whether the new copy loads. That pull request's check fails, as every pull request's check does, in observe mode or enforced. Where the branch requires the check, ask someone who can bypass the branch rules to merge it |
| **A policy file cannot be used** | A directory's policy file on the default branch | The check's summary | Fix it as you would the root policy file |

After the fix merges, allow five minutes, then comment [`@claude approvals rerun`](/docs/en/approvals-pull-requests#comment-commands-for-approvals) on each open pull request whose check hasn't updated. On one from a fork, [read the change first and add the latest commit's full SHA](/docs/en/approvals-pull-requests#pull-requests-from-forks-and-outside-contributors).

### Policy file refusal messages

If you see a refusal, fix it, because one refusal makes the whole policy file unusable.

Some messages have a fix listed here, by their opening words:

| Message | Fix |
| :- | :- |
| "no key of this name is read at this place" | Check the key's spelling and its level against [Top-level keys](/docs/en/approvals-policy#top-level-keys) and [Rule keys](/docs/en/approvals-policy#rule-keys) |
| "this names no fact and no usable classifier" | Check the name against the [facts](/docs/en/approvals-policy#if). For `repo/<name>`, check that `.claude/classifiers/<name>/def.yml` loads, beside the policy file or in a directory above it |
| "a condition has no NOT" | Write the opposite operator |
| "a login goes in single quotes inside a condition" | If the word is a login, put it in single quotes, as in `"pr/opened_by = 'ana-acme'"`. For a bot, write `bot:` and its name with no quotes, as in `"pr/opened_by = bot:dependabot"` |
| "no local has this name" | Define the local in this file or a policy file above it. Write a login or a team with no `@` |
| "this is not YAML" | Look near the line that the message names for a quote or bracket that doesn't close, or a tab. Indent with spaces |

## A classifier gave no answer or its definition is refused

To see each [classifier](/docs/en/approvals-classifiers) run's state and the reason for a missing answer, open **Classifier results** in Claude's comment on the pull request:

* **A run reached its budget**: split the pull request, or raise a `time` or `cost` that is under its [maximum](/docs/en/approvals-classifiers#budget)
* **A run had more to read than one run can handle**, for example a large diff: try a smaller pull request

Then read the title of the **Claude Approvals** check.

These next steps apply to titles about a classifier:

| Title | What to do |
| :- | :- |
| **A classifier definition is not valid**, or **This change breaks a policy file** where a policy file names the classifier | Fix the definition in this pull request. The refusal messages are under **Policy files in this change** |
| **A classifier's definition cannot be used** | Fix the definition on the default branch. A pull request that changes it shows why it's refused |
| **Cannot evaluate: classifier outside advisory** | With a policy file in a subdirectory, some custom classifiers [belong only under `advisory`](/docs/en/approvals-policy#policy-files-in-subdirectories). Move the classifier there |
| **repo/change_risk reached its run limit**, with your classifier's name, or **A classifier reached its run limit** | Push a change to the diff, or comment `@claude approvals rerun` to try again. A rerun can discard every classifier's result, passing ones too |

## Related resources

* [Work with Claude Approvals on a pull request](/docs/en/approvals-pull-requests): check titles and comment commands
* [Set up Claude Approvals](/docs/en/approvals-setup): requirements, the starter policy, and the required check
* [Claude Approvals policy file reference](/docs/en/approvals-policy): the policy file's keys