# Share session output as artifacts
Source: https://code.claude.com/docs/en/artifacts

Artifacts turn Claude Code's work into live, interactive pages on claude.ai that you can keep private, share with your organization, or publish to a public link.

> [!NOTE]
>
> Artifacts are available on Pro, Max, Ultra, Team, and Enterprise plans. See [Availability](#availability) for the full set of requirements.

An [artifact](https://claude.com/features/artifacts) is a live, interactive web page that Claude Code publishes from your session to a private URL on claude.ai. You open it in a browser, and it updates in place as the session continues. Share it from the page header when you want someone else to see it too.

![An artifact titled Deploy failures by service, with a Share button at the right of the page header. The page is a dashboard of sample data with metric cards, failures by service and cause, a chart of deploys per day, and recent failures.](https://mintcdn.com/claude-code/UCPg5ZI_NTwXUI09/images/artifacts-viewer-light.png?fit=max\&auto=format\&n=UCPg5ZI_NTwXUI09\&q=85\&s=7944147b3367ba3aeb8be7a5cf2f71b6)

## When to use an artifact

Use an artifact when terminal text is the wrong medium for what Claude produced: output that is easier to look at and interact with than to read line by line. Claude builds the page from anything your session can reach, including your codebase and data it pulls through your [connected tools](/docs/en/mcp), so the page can show things that would take paragraphs to describe. For example, ask Claude to:

* Walk a reviewer through a pull request with annotated diffs
* Render a dashboard from data the session already pulled
* Lay out several design or implementation options side by side
* Keep an investigation timeline that fills in while a long task runs
* Send a teammate a link instead of pasting output into Slack
* Publish a status board that [pulls fresh data through MCP connectors](#pull-live-data-with-mcp-connectors) each time someone opens it

See [What you can build](#what-you-can-build) for prompts that match these, and [Pull live data with MCP connectors](#pull-live-data-with-mcp-connectors) for the connector-backed board's prompt.

For an internal tool that needs a backend, deploy it on your own infrastructure instead of publishing an artifact. See [Page constraints](#page-constraints) for what an artifact's page can load.

## Create an artifact

Claude may publish an artifact on its own when the output suits a page, or you can ask for one directly. To ask, name the feature or describe the visual output you want in plain language. A good candidate is anything easier to see than to read as text, such as an annotated diff, a chart, or a set of options to compare. The prompts below are two examples; see [What you can build](#what-you-can-build) for more patterns.

```text wrap theme={null}
Make an artifact that walks through this PR with the diff annotated inline.
```

```text wrap theme={null}
Build a dashboard artifact of last week's deploy failures by service and keep it updated as you investigate.
```

The artifact stays private to you until you [share it](#share-an-artifact).

After the first publish, Claude prints the URL, and your browser opens to the new page.

* **Reopen the page**: press `Ctrl+]` to reopen the session's most recent artifact
* **See this session's artifacts**: a `⧉` pill below the prompt shows the artifact's name, or a count when the session has several. In [fullscreen mode](/docs/en/fullscreen), click it to open the [`/artifacts`](#find-an-artifact-again) list
* **Keep the browser from opening**: set `CLAUDE_CODE_ARTIFACT_AUTO_OPEN=0` in your environment
* **Remote Control**: if you sent the prompt through [Remote Control](/docs/en/remote-control) from claude.ai, Claude Desktop, or the Claude mobile app, no tab opens on the machine running the session. The browser opens there the next time Claude publishes the artifact from a prompt you type at the terminal

Claude picks the artifact's title and a browser-tab icon that matches what the page is, such as a chart or a calendar. The title appears in your [gallery of artifacts](#find-an-artifact-again) on claude.ai and in shared links. Ask Claude for a specific title or tab icon if you want one.

If Claude responds that it can't publish, or writes a local HTML file without a link, artifacts aren't enabled for your session. Check the [Availability](#availability) requirements. If the terminal shows `Artifacts need a claude.ai login`, see [that error's entry](/docs/en/errors#artifacts-need-a-claude-ai-login) for how to sign in.

### When Claude Code asks before publishing

Depending on your permission mode, a new artifact that Claude publishes in response to a prompt you type can go through without a permission prompt. For a cloud scheduled task, see [When a run publishes an artifact without asking](/docs/en/routines#when-a-run-publishes-an-artifact-without-asking).

Outside `bypassPermissions` mode, the publish needs your approval in cases such as these, or the classifier's review in [auto mode](/docs/en/permission-modes#eliminate-prompts-with-auto-mode):

| When | What Claude Code does |
| :- | :- |
| The session is in [plan mode](/docs/en/permission-modes#analyze-before-you-edit-with-plan-mode) | Asks before the first publish of each artifact |
| The publish declares runtime capabilities for the page, such as [connector calls](#pull-live-data-with-mcp-connectors) or [file downloads](#offer-a-file-download) | Asks before that publish |
| You shared the artifact publicly | Asks at least once per conversation before changing it, and before each reply to a comment on it |
| Claude publishes in a turn that a [session-scoped scheduled task](/docs/en/scheduled-tasks) firing in your session started, rather than a prompt you typed | Asks before the first publish of each artifact |
| Claude publishes from a file it can't read without your approval | Asks before publishing, or refuses the file. An allow rule for the `Artifact` tool doesn't count as approval |
| In [Manual](/docs/en/permission-modes) or `acceptEdits` mode, Claude makes a small change to an artifact's file it can't edit without your approval, such as a project file in Manual mode | Asks before publishing the change. You're asked even if an allow rule covers the `Artifact` tool, because the edit to the file needs your approval |

To let Claude read a file outside your [working directories](/docs/en/permissions#working-directories) without your approval, add its folder as a working directory with [`--add-dir`](/docs/en/cli-reference#cli-flags) at launch or `/add-dir` during the session.

If a publish prompt includes a sentence such as `Also makes 1 edit to that file on disk.`, Claude is changing the artifact's file and publishing it in one step. When you approve the prompt, Claude Code publishes the page, then writes the change to your file.

## Update an artifact

Ask Claude to revise the page, or let a long-running task republish as it makes progress. Claude publishes again to the same URL.

```text wrap theme={null}
Add a per-region breakdown below the summary chart and republish.
```

To update an artifact from a different session, give Claude its URL, or attach it with [`/artifacts`](#find-an-artifact-again).

```text wrap theme={null}
Update https://claude.ai/code/artifact/5fbea6f3-... with today's numbers.
```

### Turn off one-step artifact updates

A one-step update is a small change Claude makes to an artifact's file as part of a publish, instead of through an `Edit` or `Write` call.

To turn one-step updates off, set [`CLAUDE_CODE_ARTIFACT_PUBLISH_EDITS`](/docs/en/env-vars) to `0`. This example adds the variable to the `env` block in `~/.claude/settings.json`:

```json theme={null}
{
  "env": {
    "CLAUDE_CODE_ARTIFACT_PUBLISH_EDITS": "0"
  }
}
```

Then quit and relaunch Claude Code, because a running session doesn't reread the variable.

## Find an artifact again

Run `/artifacts` in Claude Code to list the artifacts you own and the ones shared with you. The current session's artifacts come first, under **This session**.

Select an artifact, then press one of these keys:

* **`Enter`**: opens it in your browser when it's already attached to the current session, and attaches it when it isn't
* **`o`**: opens it in your browser
* **`c`**: copies its link
* **`d`**: outside a [cloud session](/docs/en/claude-code-on-the-web), permanently deletes an artifact you own after you confirm. Its link stops working for everyone, including you

Claude Code reads the list from your claude.ai account, so `/artifacts` works in a new session and after `/clear`, when an artifact's link has scrolled out of the terminal. In a browser, your gallery at [claude.ai/code/artifacts](https://claude.ai/code/artifacts) lists the artifacts you've created.

## Share an artifact

A new artifact from your session or [cloud scheduled task](/docs/en/routines) starts private. To share it, open the artifact in your browser and use the **Share** control in the page header.

Some viewers can see who published the artifact:

* **Signed-in viewers in your organization**: they see your name in the title menu of an artifact shared within your organization, and in the page header of a public artifact
* **Other viewers of a public link**: they see your username if you've added the artifact to your [Claude profile](https://support.claude.com/en/articles/18519800). Otherwise, they see `Content is user-generated and unverified.` instead of your name

Who you can share with depends on your plan:

* **Within your organization**: on Team and Enterprise plans, grant access to specific people in your organization, or to everyone in it. Viewers sign in to claude.ai as members of your organization to see the page.
* **People with access to a shared folder**: on Team and Enterprise plans, move the artifact to a folder that you own or are an editor of. Move it from the [Artifacts page](https://claude.ai/artifacts), which is available if you can use claude.ai chat. Everyone with access to the folder can then open it, and the folder's owner and editors can change it.
* **Publicly**: share a link that anyone on the internet can open, with no claude.ai sign-in required. On Team and Enterprise plans, an Owner [controls public sharing](#control-public-sharing).

### Link to a specific view

If a page has several views, such as tabs or sections, you can link to one of them directly. Ask Claude for the links:

```text wrap theme={null}
Give me a link to each tab of the deploy failures dashboard.
```

Each link is the artifact's link with an anchor on the end, such as `#overview`.

### Let someone edit with you

On Team and Enterprise plans, you can make someone an editor of an artifact. In its [share dialog](#share-an-artifact), add a person and select **Editor** as their role.

An editor publishes new versions the same way you [update the artifact from another session](#update-an-artifact): they give Claude the artifact's URL, or attach it from [`/artifacts`](#find-an-artifact-again), and Claude pulls the current content and republishes with their changes. Everyone with the page open sees each update live.

## Read an artifact shared with you

When someone shares an artifact with you, you can have Claude read it: give Claude its URL, or attach it from [`/artifacts`](#find-an-artifact-again).

Claude Code can save the page's full source to a local file, which Claude can open.

Claude Code can ask for your approval before the [Artifact tool](/docs/en/tools-reference) reads an artifact in these cases, in addition to any prompt your permission mode or rules call for:

* **Cloud session without network access**: for a [cloud environment](/docs/en/cloud-environments#access-levels), that's the **None** level. In [auto mode](/docs/en/permission-modes#eliminate-prompts-with-auto-mode), the classifier can approve instead; in a [Cowork](https://claude.com/product/cowork) session, the approval is yours alone.
* **Another organization's public artifact**: the tool asks you first, even in auto mode. Where Claude Code can't ask you, such as in `bypassPermissions` mode, the tool can't read one you haven't approved in this conversation. The tool can read these artifacts only while [feature-flag fetching](/docs/en/env-vars#features-that-need-feature-flag-fetching) is on.
* **Unconfirmed owner or network setting**: when Claude Code can't confirm who made the artifact, or can't confirm a cloud session's network setting, it asks, and your approval covers that one request. In [auto mode](/docs/en/permission-modes#eliminate-prompts-with-auto-mode), the classifier can approve or block the read instead of asking you.
* **Plan mode**: in [plan mode](/docs/en/permission-modes#analyze-before-you-edit-with-plan-mode), Claude Code asks before the Artifact tool reads an artifact someone else in your organization made.

When Claude reads the artifact with WebFetch, WebFetch's own [prompting rules](/docs/en/tools-reference#webfetch-tool-behavior) still apply.

## Collect comments on an artifact

To let people in your organization comment on an artifact, open the [share dialog](#share-an-artifact) and give them the **Commenter** role. You can have Claude read their comments and reply to them. You need Claude Code v2.1.221 or later. To have Claude read the comments, do one of these:

* **Ask Claude to read them**: give Claude the artifact's URL and ask for the comments.
* **Send a comment to Claude**: in a thread on the page, send a comment with the **Send to Claude** checkbox selected, or mention `@claude` in one. Either way, you activate the thread. Only people who can edit the artifact can send a comment to Claude.

Claude can reply to or resolve only a thread you activated. Threads nobody activated stay open until a person resolves them on the page. People reading a thread see your name on the replies from your session, as `Claude · via <your name>`.

If you share an artifact publicly, people whose only access is the public link don't see its comments and can't add any. Existing comment threads stay on the artifact, and you and its editors can still read and reply to them.

To ask for the comments yourself, give Claude the URL:

```text wrap theme={null}
Read the comments on https://claude.ai/code/artifact/5fbea6f3-... and make the changes the commenters ask for.
```

Before v2.1.326, Claude needs [feature-flag fetching](/docs/en/env-vars#features-that-need-feature-flag-fetching) on to read or watch comments.

### Let Claude reply to comments on its own

After your session publishes an artifact, Claude Code watches that artifact for comments. When you send Claude a comment on the artifact, the comment reaches your session right away, and Claude can read the thread and reply without you asking.

You need Claude Code v2.1.228 or later.

Your [permission mode](/docs/en/permission-modes) decides what Claude does when you send Claude a comment:

* **Claude replies on its own**: if you're in a permission mode that lets Claude post the reply without asking you, Claude reads the thread and replies.
* **Claude waits for you**: outside plan mode, when posting the reply [would need your approval](#when-claude-code-asks-before-publishing), you see `Comments are waiting on Artifact: <name>`. Claude then asks you for approval to read the thread, and again to post the reply. If you don't see a notice for a later comment, ask Claude to read and reply.
* **Claude pauses in plan mode**: you see `Comments are waiting on Artifact: <name>`, and Claude doesn't reply until you leave plan mode and ask it to read and reply. You may not see the notice for every comment.

When another editor sends Claude a comment, the comment can also reach a session on your computer, and Claude can read the thread without you asking. Claude can answer in that thread once you've sent your own comment to Claude there.

After 60 comments or thread activations from other editors on an artifact within an hour, Claude skips their new comments there until that hour's comments age out.

Run `/tasks` to see the artifacts your session is watching. `/tasks` groups the watches Claude Code started on its own under the **System tasks** row. Press `Enter` on that row to list them.

You can stop Claude from replying on its own in any of these ways:

* **Press Ctrl+C once at an idle, empty prompt**: Claude pauses replying on every artifact your session is watching. Replies start again after you send your next message.
* **Stop the task in `/tasks`**: Claude stops replying on that artifact. Publishing the artifact again doesn't start replies again, and the stop still applies when you resume the session later. You can ask Claude to resume replies on that artifact, but Claude can't always do so.
* **Press `Ctrl+X Ctrl+K` twice within 3 seconds**: the chord that [stops every running background subagent](/docs/en/interactive-mode#general-controls) also stops Claude from replying on every artifact for the rest of the session. Asking Claude to resume replies doesn't undo this stop.

If you see `Stopped watching Artifact: <name>` followed by `(idle)`, `(connection lost)`, or `(made room for a newer watch)`, ask Claude to republish the artifact to restart the watch. A watch that Claude Code started on its own can end after several hours without activity.

## Pull live data with MCP connectors

An artifact can call [MCP connectors](/docs/en/mcp#use-mcp-servers-from-claude-ai) each time someone views it, so the page shows current data rather than a snapshot from the session that built it. Connector calls from artifacts are available on Pro, Max, Ultra, Team, and Enterprise plans and require Claude Code v2.1.209 or later. On earlier versions, Claude publishes the page with whatever data the session gathered while building it.

To create a connector-backed page, name the connector and the data you want in your prompt:

```text wrap theme={null}
Build a dashboard artifact of our open pull requests that pulls the live list through my GitHub connector when the page loads.
```

Use a connector from your claude.ai account. Local MCP servers you configure in Claude Code, such as servers from `.mcp.json`, can supply data while Claude builds the page, but the published page can't call them.

The page fetches data when it loads and can refresh on an interval or when a viewer uses a refresh control on the page. Responses are cached in the viewer's browser, so a reopened page renders from the cached responses immediately, then updates with fresh results.

### How connector calls work for viewers

By default, when a published page calls a connector, the call uses the account of the person viewing the page, not the account of the person who published it:

* **Each viewer uses their own connectors**: calls go through the viewing account's connected tools, so two people opening the same dashboard can see different data depending on what their accounts can access. The page never sees anyone's credentials; claude.ai makes the calls on the page's behalf.
* **Viewers approve access first**: claude.ai asks each viewer for permission before the page's first connector call. A viewer who declines, or who hasn't connected a connector the page uses, still sees the page without its live sections.
* **Actions use the viewer's account too**: a page can offer controls that invoke connector tools with side effects, such as posting a message or updating an issue. The action goes through the account of whoever selects the control.

When you plan to share a connector-backed page, ask Claude to include a fallback message in each live section that names the connector it needs. A viewer who's missing the connection then sees what to connect instead of an empty section.

You can [share a connector-backed page](#share-an-artifact) within your organization or publicly, as your plan and organization settings allow. Connector calls don't run for a viewer who opens the public link without signing in to claude.ai, or from outside your organization. That viewer sees the page without its live sections.

> [!WARNING]
>
> If you turn on [live sharing](https://support.claude.com/en/articles/17454700-get-started-with-claude-data#h_9b12806a2a) for a dashboard, the calls you share run through your account. Check what data the dashboard shows before you share it.

### The page shows no live data for a viewer

When a connector-backed page renders but its live sections stay empty for a viewer in your organization, work through these causes:

* **The viewer hasn't connected the connector**: they can add it at [claude.ai/customize/connectors](https://claude.ai/customize/connectors), then reload the page.
* **The viewer declined the permission ask**: a denial lasts for the rest of that page load. Reloading the page brings the permission ask back.
* **Connector calls are turned off for the organization**: an Owner controls the [**Enable artifact connectors** toggle](#control-connector-calls-from-artifacts) in admin settings.
* **The page calls tool names the connector doesn't expose**: the affected sections stay empty for everyone, including you. This can happen when a page names the individual tools behind a gateway-style connector that exposes only a few tools of its own. Ask Claude to fix the tool names the page calls and publish it again.

## Offer a file download

An artifact can offer [viewers](#share-an-artifact) a file that the page generates, such as a CSV export of a table or a PNG of a chart. They save it through a button or other control that uses the downloads capability that claude.ai gives artifacts.

The artifact viewer on claude.ai blocks any download the page starts itself, including links to `data:` or `blob:` URLs. If a page has download buttons built that way, ask Claude to rebuild them with the downloads capability.

To offer a file, ask for the control and the file format in your prompt:

```text wrap theme={null}
Add a button that downloads this table as a CSV file.
```

Claude declares the downloads capability as part of publishing.

People in your Team or Enterprise organization can save files from most artifacts you share with them, even with the **Viewer** role. If someone with that role can't save a file, try giving them a higher role, such as **Commenter**, in the [share dialog](#share-an-artifact). People outside your organization whose only access is a public link can't use the download control on your page.

## What you can build

An artifact is a web page, so anything you can express in HTML, CSS, and inline JavaScript is in scope. The patterns below come up most often.

### Walk through a change

Ask for a page that renders a diff or a design change with annotations beside the relevant lines, so reviewers can read your reasoning next to the code instead of reconstructing it from a description.

```text wrap theme={null}
Make an artifact that walks through this PR. Render the diff with margin annotations and color-code findings by severity.
```

### Compare alternatives

Ask for several variants on one page so you can evaluate them against each other. This works for layouts, copy, API shapes, or implementation plans.

```text wrap theme={null}
Make an artifact with four distinctly different layouts for the settings panel. Vary density and grouping, and lay them out as a grid with a one-line tradeoff under each.
```

### Tune with interactive controls

Ask for sliders, toggles, or input fields bound to whatever you are adjusting, so you can explore values directly instead of describing them.

```text wrap theme={null}
Build an artifact with sliders for the easing curve, duration, and delay so I can try values on this transition. Show the animation live as I move them.
```

### Bring the result back to your session

An artifact can act as a lightweight editor for a decision you then send back to Claude. Ask for an export control that produces text you can paste into the terminal, so the result of interacting with the page flows back into the session instead of staying on the page.

```text wrap theme={null}
Make a triage board artifact with each open issue as a draggable card across Now, Next, Later, and Cut columns. Add a "Copy as prompt" button that gives me the final ordering to paste back here.
```

### Track work in progress

Ask Claude to keep an artifact current while a long task runs, so anyone with the link can follow along without reading the terminal.

```text wrap theme={null}
Turn this migration plan into a checklist artifact. Check items off as you complete them and add a note for anything you skip.
```

## Improve the visual design

When Claude builds an artifact, it looks for an existing design system in your project before choosing its own palette, typography, and layout. Design tokens are the named color, typography, and spacing values your design system reuses.

To keep artifacts consistent with your product's branding, record your design tokens where Claude can find them, such as the project's [CLAUDE.md](/docs/en/memory) or a theme file in your repository:

```markdown theme={null}
## Design system

- Colors: primary #1a4d8f, accent #f59e0b, surface #f8fafc
- Typography: Inter for body, JetBrains Mono for code
- Spacing: 8px scale, 6px border radius
```

Claude treats your design system as higher precedence than its own choices, and your prompt as higher precedence than both. The heading and format above are an example; any clear list of colors, fonts, and spacing works.

For typography, Claude can load a typeface from Google Fonts. Claude inlines any other typeface as a `@font-face` data URI and gives every typeface a fallback stack, so the page still renders if a font doesn't load. To use a specific typeface, name it in your prompt or your design system.

## Start an artifact from a template

The [artifact templates](https://support.claude.com/en/articles/17153992-what-are-artifacts-and-how-do-i-use-them#h_11d5a9a5fa) on your claude.ai account also work from Claude Code. For example, use the [Claude Design](https://support.claude.com/en/articles/14604416-get-started-with-claude-design) template for a visual design, or the [Claude Docs](https://support.claude.com/en/articles/16923645-get-started-with-claude-docs) template for a document other people will read and edit. Your account can include others, such as Sheets, Whiteboards, or Data. To see which ones your session has, ask Claude to list the artifact templates available to you.

To use a template from Claude Code, you need:

* A session where [artifacts are available](#availability)
* On Team and Enterprise plans, the template turned on for your organization. If it's off, ask an Owner to [turn the template on](https://support.claude.com/en/articles/16994751-artifacts-admin-guide-for-team-and-enterprise-plans#h_6e06d8f1a8) under [**Organization settings > Artifacts**](https://claude.ai/admin-settings/artifacts) on claude.ai.
* On Enterprise plans with custom roles, a role that [includes the template](https://support.claude.com/en/articles/16994751-artifacts-admin-guide-for-team-and-enterprise-plans#h_d830917488)
* For the Docs and Sheets templates, the [Claude Docs connector](#write-a-document-with-claude-docs), which Claude uses to write the content of both. If you [turned the connector off](/docs/en/mcp#disable-claude-ai-connectors), turn it back on first.
* Claude Code v2.1.265 or later, if you start the Design template with its [`/design` command](#draft-a-design-canvas)

To start from a template, name it or describe what you want, such as "write this plan up as a doc for the team" or "make a shared task spreadsheet". Claude picks the matching template, fills it from your request and from what the session already has, and gives you the link. To get a file instead, name the format, such as `.csv`.

To edit the artifact yourself, open the link, which goes to that template's editor on claude.ai. You can also keep asking Claude for changes from your session. For export formats, see [View and export](https://support.claude.com/en/articles/17153992-what-are-artifacts-and-how-do-i-use-them#h_1403132eb8).

### Draft a design canvas

To mock up a UI, a screen flow, a landing page, or a poster rather than build a page, run `/design` with a brief. Claude drafts the design as artboards on one canvas and publishes the canvas as a Claude Design artifact. The brief names what you want drawn:

```text wrap theme={null}
/design a settings screen for a mobile banking app
```

Open the published artifact in a desktop browser to review the artboards. Select an element on an artboard and change it, and your edits save automatically. You can export each artboard as PNG or PDF.

### Write a document with Claude Docs

Claude Docs reaches Claude Code as a claude.ai [connector](/docs/en/mcp#use-mcp-servers-from-claude-ai) rather than a command. When it's connected, `/mcp` lists it as `claude.ai Claude Docs`. A request for a document meant for other people then goes to Claude Docs instead of an artifact page: a spec, a proposal, or a write-up of the plan you worked through in the session. Claude gives you the doc's link when it's drafted.

A document that belongs in the codebase, such as a README, stays a file. To get a file for something Claude would otherwise put in Claude Docs, name the format, such as `.docx` or a Markdown file in the repository. To turn off only the `claude.ai Claude Docs` connector, see [Disable claude.ai connectors](/docs/en/mcp#disable-claude-ai-connectors). Keep the connector on if you use the Sheets template, which needs it too.

## Sync a design system from your repository

[`/design-sync`](/docs/en/commands#all-commands) publishes the components in a React design system's repository to claude.ai as a [Design System artifact](https://support.claude.com/en/articles/14604397), so your designs use your real components.

Run `/design-sync` at the Claude Code prompt in the repository, optionally with a hint such as the design system's name:

```text wrap theme={null}
/design-sync Acme DS
```

If the repository has no earlier sync, Claude asks you to confirm a name, creates a new artifact, and gives you its link. A first-time sync verifies every component and can take a few hours on a large repository. The new artifact is private to you until you [share it](#share-an-artifact). To keep syncing to the same artifact, do the following:

* **Change the design system in the code**: the artifact's page is read-only after a sync, so edit the code and run `/design-sync` again.
* **Commit `.design-sync/artifact.json`**: Claude records the artifact's link in this file, so you and your teammates update the same artifact on later syncs.
* **Let teammates sync**: on Team and Enterprise plans, make them [editors](#let-someone-edit-with-you) of the artifact so their syncs can publish to it.

### Sync to a design system that moved from standalone Claude Design

If your repository synced to standalone Claude Design at claude.ai/design, which has closed, find the artifact that your design system moved to and give `/design-sync` its link.

**1. Find the artifact's link**

Open [**Design systems** settings](https://claude.ai/settings/design-systems) on claude.ai, select the design system, and copy the artifact's link. If the design system is missing or tagged **Standalone**, your next step depends on who owns it:

* **You own it**: check [whether and how you can move it](https://support.claude.com/en/articles/17440474-move-from-standalone-claude-design-to-claude), then repeat this step.
* **Someone else owns it**: ask for the link. If it hasn't moved, send them the [move guide](https://support.claude.com/en/articles/17440474-move-from-standalone-claude-design-to-claude).

**2. Get edit access to the artifact**

If someone else owns the artifact, ask them to make you an [editor](#let-someone-edit-with-you).

**3. Start the sync**

Run `/design-sync`.

**4. Give Claude the artifact's link**

When Claude asks where to sync, answer with the artifact's link. If the sync stops without asking, check the [`/design-sync` requirements](#design-sync-requirements).

**5. Check the files and confirm**

You can't undo this sync's changes to the artifact. When Claude shows the artifact's link and the files to replace or remove, decide whether you need the current versions of those files:

* **You don't need them**: confirm.
* **You need them or aren't sure**: decline, open the artifact's link, and select **Duplicate** in the title menu to keep a backup. If **Duplicate** is unavailable, ask the owner to duplicate the artifact. Then run `/design-sync` again and confirm.

To sync to a new artifact instead, ask for a new Design System artifact when Claude asks where to sync. If the old design system has moved or moves later, you have two artifacts for one design system.

### Check why `/design-sync` didn't publish an artifact

If `/design-sync` says it can't publish, offers only to build locally, or ends by saying it can't reach standalone projects, fix whichever of these requirements you're missing. Then start a new session and run `/design-sync` again.

| Check | What you need |
| :- | :- |
| Version | Claude Code v2.1.334 or later, or v2.1.329 or later with [feature-flag fetching](/docs/en/env-vars#features-that-need-feature-flag-fetching) on |
| Telemetry or feature flags off | You can keep `DISABLE_TELEMETRY`, `DO_NOT_TRACK`, or `CLAUDE_CODE_DISABLE_FEATURE_FLAGS` set on v2.1.334 or later, so update if your version is earlier. To publish with one set, also leave `ANTHROPIC_BASE_URL` unset or pointing at `api.anthropic.com`. |
| Session | A local session where [artifacts are available](#availability) for your plan and sign-in. [Cloud sessions](/docs/en/claude-code-on-the-web) and [`claude remote-control`](/docs/en/remote-control) sessions can't sync to an artifact. |
| First artifact on Team or Enterprise | **Design systems** turned on under [**Organization settings > Artifacts**](https://claude.ai/admin-settings/artifacts), plus the [**Design systems** capability](https://support.claude.com/en/articles/16994751-artifacts-admin-guide-for-team-and-enterprise-plans#h_d830917488) if your organization uses custom roles. The setting is off by default on Enterprise. Ask an Owner for either. |
| Existing artifact | You own the artifact or are an [editor](#let-someone-edit-with-you), and it has no [public link](#share-an-artifact). The owner can make you an editor or remove the public link. |
| Size | At most 4,080 published files and 256 MiB in total. Count up to two files per component, plus the moved files on your first sync after a [move from standalone](#move-a-design-system-from-standalone-claude-design). To fit, tell Claude which components to exclude, and commit the `.design-sync/config.json` change. Before v2.1.334, a sync can stop at about 1,000 files, so update Claude Code. |

## Page constraints

Each artifact is served under a strict Content Security Policy (CSP) that limits what the page can do.

| Constraint | Effect |
| :- | :- |
| External fonts and scripts | The page can load typefaces from Google Fonts. It can load scripts from [six public CDN hosts](/docs/en/network-config#third-party-hosts-for-artifact-fonts-and-libraries): cdnjs, Tailwind, jQuery, unpkg, Plotly, and selected paths on jsDelivr such as `/npm/`. |
| Other external requests | The CSP blocks the page from loading scripts from other hosts. An image from your server or a `fetch`, XHR, or WebSocket call to your API fails. [Connector calls](#pull-live-data-with-mcp-connectors) go through claude.ai, which makes the network call itself. |
| Downloads | To let people save a file the page generates, Claude declares the downloads capability. See [Offer a file download](#offer-a-file-download). |
| Source file types | Claude publishes the page as HTML. [Publishing fails](/docs/en/errors#the-source-file-is-not-valid-utf-8-text) if the page doesn't decode as text or contains the replacement character `U+FFFD`. |
| Source location | A file at a path that names a network host is refused without being read. See [Not published: that file is on a network share](/docs/en/errors#not-published-that-file-is-on-a-network-share) for which paths are refused and the mapped-drive exception on Windows. |
| Rendered size | The rendered page must be 23 MiB or smaller. A page over 16 MiB requires Claude Code v2.1.348 or later. Large embedded images are the usual cause when a publish fails for size. |

Generating an artifact uses output tokens like any other response, and a styled page is more token-intensive than the same content as terminal text. Inline CSS, JavaScript for interactive controls, and especially images embedded as data URIs are the main contributors. To reduce an artifact's token cost:

* Prefer SVG, or HTML and CSS, for diagrams over embedded raster images
* Omit interactivity you do not need
* Have the page summarize large datasets rather than inline them in full

## Availability

Artifacts require every condition below. When one is not met, Claude writes a local HTML file or says it cannot publish instead.

| Requirement | Available when |
| :- | :- |
| Plan | Pro, Max, Ultra, Team, or Enterprise. On Pro, Max, and Ultra plans, artifacts are private to you until you share them, and no admin management applies. On Team and Enterprise plans, artifacts are on by default, and an Owner can [turn them off for the organization](#manage-artifacts-for-your-organization) in claude.ai admin settings. |
| Authentication | The session is backed by a claude.ai account: sign in with `/login` in the CLI or desktop app. Claude Tag sessions need no sign-in step. Sessions using an API key, [gateway token](/docs/en/llm-gateway), or cloud-provider credential cannot publish. |
| Model provider | Anthropic API. Not available on [Amazon Bedrock](/docs/en/amazon-bedrock), [Google Cloud's Agent Platform](/docs/en/google-vertex-ai), or [Microsoft Foundry](/docs/en/microsoft-foundry). |
| Organization policy | HIPAA and [Zero Data Retention](/docs/en/zero-data-retention) are not enabled for the organization. |
| Encryption keys | The organization doesn't use [customer-managed encryption keys](https://platform.claude.com/docs/en/manage-claude/cmek-coverage-claude-enterprise) (CMEK), or an Owner has [turned artifacts on](#enable-or-disable-artifacts) for the organization. |
| Surface | Claude Code CLI, [VS Code extension](/docs/en/vs-code), the Claude desktop app version 1.13576.0 or later, or a [cloud session](/docs/en/claude-code-on-the-web). [Claude Tag](https://claude.com/docs/claude-tag/overview) sessions can also publish artifacts when both Claude Tag and artifacts are enabled for the organization. Sessions served by [`claude remote-control`](/docs/en/remote-control) can publish artifacts when you started the session yourself. Requires Claude Code v2.1.281 or later. |

Artifacts are off by default in these cases:

* In organizations that use CMEK
* In the [Agent SDK](/docs/en/agent-sdk/overview), the GitHub Action, and MCP-server contexts
* When you run Claude Code with the [`-p` flag](/docs/en/headless) from your own terminal or scripts
* When the [`CLAUDE_CODE_DISABLE_NONESSENTIAL_TRAFFIC`](/docs/en/env-vars) variable is set

Whether artifacts are allowed for your organization comes from your organization's policy, which Claude Code loads from `api.anthropic.com`. When Claude Code can't load the policy, artifacts are unavailable. When you ask for one, Claude says why.

If a proxy, VPN, or web filter is involved, ask whoever runs it to let `api.anthropic.com` through. Claude Code keeps retrying in the background, and artifacts become available once the policy loads and allows them.

## Disable artifacts

To turn artifacts off for your own sessions regardless of your organization's setting, use any of:

| Where | What to do |
| :- | :- |
| [`/config`](/docs/en/commands#all-commands) | Turn the **Artifacts** row off, which writes [`"enableArtifact": false`](/docs/en/settings-reference#enableartifact) to your user settings |
| [Settings file](/docs/en/settings) | Set `"enableArtifact": false`. The deprecated `"disableArtifact": true` also turns artifacts off |
| [Environment variable](/docs/en/env-vars) | Set `CLAUDE_CODE_DISABLE_ARTIFACT=1` |
| [Permission rule](/docs/en/permissions) | Add `Artifact` to `permissions.deny`. To restrict artifact reads instead, add a [`WebFetch(domain:claude.ai)` rule](/docs/en/permissions#allow-or-deny-every-fetch) to `deny` or `ask` |

Once you turn artifacts off in a [`--settings`](/docs/en/cli-reference#cli-flags) file or with `CLAUDE_CODE_DISABLE_ARTIFACT`, or your administrator turns them off in [managed settings](/docs/en/server-managed-settings), no settings file turns them back on.

You can also set `"enableArtifact": false` in a project's [`.claude/settings.json` or `.claude/settings.local.json`](/docs/en/settings#where-claude-code-looks-for-each-file) to turn artifacts off for sessions that load that file. An `"enableArtifact": true` in either file doesn't turn them back on. Honoring the key in project and local settings requires Claude Code v2.1.242 or later.

## Manage artifacts for your organization

Owners on Team and Enterprise plans control artifacts from [claude.ai admin settings](https://claude.ai/admin-settings/artifacts). Artifact content is stored on Anthropic-operated infrastructure.

### Enable or disable artifacts

To enable or disable artifacts for the whole organization, go to [**Organization settings > Artifacts**](https://claude.ai/admin-settings/artifacts) and use the **Artifacts** toggle. On Enterprise plans with role-based access control, you can additionally scope artifacts to specific roles: go to [**Organization settings > Roles**](https://claude.ai/admin-settings/roles), edit a role, and set the **Artifacts** permission.

### Control connector calls from artifacts

[Connector calls from artifacts](#pull-live-data-with-mcp-connectors) have their own toggle, separate from the **Artifacts** toggle that turns artifacts on or off. Go to [**Organization settings > Capabilities**](https://claude.ai/admin-settings/capabilities) and use the **Enable artifact connectors** toggle. The same toggle governs connector calls from artifacts created in claude.ai conversations.

### Control public sharing

Public sharing is off by default on Team and Enterprise plans. If your organization uses customer-managed encryption keys (CMEK), members can't share artifacts publicly.

To let members publish artifacts to public links that anyone can view without signing in, go to [**Organization settings > Artifacts**](https://claude.ai/admin-settings/artifacts) and turn on **External sharing** under the **Artifacts** toggle. Turning it back off blocks access through existing public links without changing each artifact's audience; access resumes if you re-enable it.

### Set a retention policy on Enterprise plans

To set how long artifacts are kept before automatic deletion, go to [**Organization settings > Data and privacy**](https://claude.ai/admin-settings/data-privacy-controls). You can set separate retention periods for artifacts that are still private to their author and artifacts that have been shared.

### Audit artifact activity with the Compliance API

On Enterprise plans, query the Compliance API's [Activity Feed](https://platform.claude.com/docs/en/manage-claude/compliance-activity-feed) to see who published, shared, or deleted an artifact. To find the activity types to filter by, expand `activity_types` in the [Activity Feed reference](https://platform.claude.com/docs/en/api/compliance/activities/list) and look for names that contain `artifact`.

### Allowlist the viewer domain

The viewer on claude.ai loads each artifact from a sandboxed `*.claudeusercontent.com` origin. If your organization restricts outbound network access, add that domain to your allowlist alongside `claude.ai`. See [Network access requirements](/docs/en/network-config#network-access-requirements) for the full list.

Artifacts can also load fonts and JavaScript libraries from [third-party hosts](/docs/en/network-config#third-party-hosts-for-artifact-fonts-and-libraries).

### List and delete artifacts with the Compliance API

On Enterprise plans, use the Compliance API's [artifact endpoints](https://platform.claude.com/docs/en/api/compliance/apps/code/artifacts) to list your organization's artifacts, download a version's content, or delete an artifact.

## Related resources

* Browse [prompting patterns and workflows](/docs/en/prompt-library) that pair with artifacts
* Turn an artifact prompt you reuse into a [skill](/docs/en/skills) so you can invoke it as a command
* [Connect MCP servers](/docs/en/mcp) so Claude can pull data into an artifact while it builds the page