# Best practices for Claude Code
Source: https://code.claude.com/docs/en/best-practices

Get more out of Claude Code: tell Claude what it can't see, give it a check to run, and enforce the rules that can't have exceptions.

Claude Code is built in a way that, in most cases, your first plain prompt in a fresh session already does the right thing, without any setup on your part.

For example:

* To let commands run without you approving each one, new terminal and VS Code sessions start in [auto mode](/docs/en/permission-modes#eliminate-prompts-with-auto-mode).
* To keep your main conversation focused while independent work happens in parallel, Claude can delegate to [subagents](/docs/en/sub-agents).
* To keep a long session going without you managing it, your conversation is compacted automatically before the context window fills.

This page covers what to do when the defaults aren't enough. That usually happens when your project has knowledge, rules, or constraints that Claude can't see from the code alone:

* A deploy process that lives in someone's head
* A file that must never be read
* A check that has to pass before anything counts as done
* A budget you need to stay under

No default can know those things about your project, so this is where a small amount of setup on your side pays off.

When a session doesn't go the way you expected, it's almost always one of these:

* Claude built something different from what you had in mind, or it has to rediscover the same fact at the start of every session. It's missing information it can't get from reading the repo. See [Tell Claude what it can't see](#tell-claude-what-it-cant-see).
* Claude said it was done and it wasn't quite, usually because it had no way to check its own work. See [Give Claude a check to run](#give-claude-a-check-to-run).
* Claude did something that must never happen in this repo, or skipped a step that must always happen. A prompt alone can't guarantee either of those. See [Enforce the rules that can't have exceptions](#enforce-the-rules-that-cant-have-exceptions).
* Claude got it right, but it took more time, tokens, or permission prompts than the task was worth. See [Change a default](#change-a-default).

[Let Claude run without you](#let-claude-run-without-you) applies the same four points to unattended runs, and [What you can stop doing](#what-you-can-stop-doing) lists the advice that current models have made unnecessary.

> [!NOTE]
>
> Setup for a whole team is on a separate page: [Set up Claude Code for your organization](/docs/en/admin-setup).

## Deterministic and non-deterministic instructions

Every instruction you give Claude Code is one of these:

1. Non-deterministic: you write the instruction, and Claude (the model) reads it. This can be your prompt, `CLAUDE.md`, or a skill. The model then decides what to do with this information. It usually follows your commands, and current models are good at understanding your intent without much context, but there's no *guarantee* that it'll follow your instructions.
2. Deterministic: you configure the instruction, and Claude Code (the harness) applies it instead of leaving it to the model. This can be a hook, a deny rule, or a managed setting.

Most things in Claude Code come in both forms:

| | Non-deterministic (Claude decides) | Deterministic (you configure) |
| :- | :- | :- |
| What to do | Your prompt, `CLAUDE.md`, skills Claude picks up itself | Hooks, and which skills only you can start |
| What it can touch | Auto mode's classifier | Deny rules, managed settings |
| When it's done | A request for evidence, `/goal`, `/code-review` | Tests, typecheck, a `Stop` hook, CI |
| How much it spends | Effort level, Claude's own pace | `--max-turns` or [`--max-budget-usd`](/docs/en/cli-reference#cli-flags) with `-p`, a [spend limit](/docs/en/costs) you've set |
| Who has the last word | Claude's summary of what it did | Branch protection, a person who approves the merge |

Most of the time, you want Claude to decide. Almost every guideline has exceptions, and current models are good at reading the code in front of them and judging whether a guideline fits the situation. With the actual code in front of it, Claude is usually better placed to make that call than a rule you wrote in advance.

The deterministic kind is for a rule you don't want left to Claude's judgment. This doesn't have to be anything dramatic. Auto mode already [blocks the dramatic things](/docs/en/permission-modes#what-the-classifier-blocks-by-default), like a production deploy or a force push over someone's work. It's usually something specific to *your* project, and it can be as niche as you want it to be:

* Never edit the generated client in `src/gen/`
* Always run the license-header script after creating a file

You could've written either of these as a line in `CLAUDE.md` or in your prompt, and Claude would follow it nearly every time. But no matter how strongly you word it, whether Claude follows that line on a given turn is still Claude's call.

> [!TIP]
>
> If you keep adding emphasis to a `CLAUDE.md` line and Claude still misses it, that's a sign the line belongs in a hook. The reverse holds too: if you have hooks for things that are only preferences, delete them and let Claude decide.

## Tell Claude what it can't see

> [!TIP]
>
> Only write down what Claude can't find by reading the repo, or what it would otherwise spend time rediscovering every session.

Claude starts every task by reading your code, and current models are *very* good at this. They'll find your file layout, your conventions, your test framework, and how existing components are built, usually faster than you could explain them. That means Claude already knows most of what you might be tempted to write down for it.

What it can't find is the information that was never in the repo:

* A decision your team made in a meeting
* A deploy process that lives in one person's head
* The environment variable your integration tests need

There's also information that *is* in the repo but takes a few minutes of digging to find, and Claude has to redo that digging at the start of every session.

A good test before you write anything down for Claude:

1. Could it find this by reading the code?
2. Would it actually go and look?

If both are yes, leave it out.

### Write a specific prompt

A specific prompt helps for the same reason, because it gives Claude information it doesn't already have. If you name the file, describe the symptom, and say what "fixed" looks like up front, you usually save yourself a round of corrections later.

The same goes for a preference between two reasonable approaches: Claude can't read that from the code, so if you care which one it picks, say so up front.

| Instead of | Try |
| :- | :- |
| *"fix the login bug"* | *"users report login fails after the session times out. look at token refresh in src/auth/, write a failing test that reproduces it, then fix it"* |
| *"add a calendar widget"* | *"follow the pattern in HotDogWidget.php and build a calendar widget that lets you pick a month and page between years. no new libraries"* |

If you already have the thing Claude needs, hand it over instead of describing it:

* A file: type `@` and the path to [include the file contents](/docs/en/common-workflows#reference-files-and-directories) in your message.
* An image: paste the screenshot of the design or the error into the prompt.
* Command output: pipe it in from your shell with `cat error.log | claude -p "what's going on here"`.

Phrases like `think step by step` or `be thorough` are ordinary prompt text rather than keywords. The main control for how hard Claude thinks is the [effort level](/docs/en/model-config#adjust-effort-level), which [Change the model and effort](#change-the-model-and-effort) covers. Wording like that can still nudge Claude within its effort setting, but it won't lift it past it.

One phrase that does still help is `be ambitious`. Claude tends to read a request conservatively and build the smallest thing that satisfies it, since it can't see how much you were hoping for. When you want the fuller version, with the edge cases handled and the natural follow-on included, say so:

```text theme={null}
build the settings page from the mockup. be ambitious: empty and error states, the save flow wired up, keyboard navigation, not just the layout
```

That's telling Claude about scope, which only you know, rather than how hard to think.

And when you're exploring rather than fixing something specific, a vague prompt like `what would you improve in this file?` is completely fine. You'll correct a bit more as you go, and that's the trade-off.

### Brainstorm with Claude first

When you don't know exactly what you want yet, you don't have to work it all out before you prompt. Ask Claude to interview you instead:

```text theme={null}
I want to add rate limiting to the public API but haven't thought it through yet. Interview me until you could write the spec, then write it to SPEC.md.
```

Claude comes back with multiple-choice questions about the parts you haven't pinned down: per-user versus per-key limits, what happens to requests over the limit, what's out of scope. It keeps asking until the answers add up to a spec.

Once `SPEC.md` exists, start a fresh session to build from it, so the build begins with a clean context and a written definition of done. It's also the file you'll point the reviewer at later, in [Give Claude a check to run](#give-claude-a-check-to-run).

### Keep CLAUDE.md short

Claude Code loads [`CLAUDE.md`](/docs/en/memory) into every session, which means every line in it takes a little of Claude's attention on *every* task, whether it's relevant or not. That's why the file works best when it only holds what Claude couldn't work out from the code itself:

* How to confirm work in this repo: the exact test, typecheck, and lint commands, and how to run a single test file
* Places where the code is misleading: an old pattern that's everywhere but that new code must not copy, or a directory that looks unused but isn't
* Decisions that aren't in the repo: which error helper the team settled on, how deploys work, what needs a migration review
* Anything you've had to correct twice already

A `CLAUDE.md` that passes that test stays short:

```markdown CLAUDE.md theme={null}
# Commands
- Install: pnpm install
- Run one test file: pnpm vitest run path/to/file.test.ts
- Typecheck: pnpm tsc --noEmit

# Conventions
- Use the error helpers in src/lib/errors.ts, never throw raw strings
- src/legacy/ is still live but don't copy its patterns into new code

# Gotchas
- Integration tests need DATABASE_URL set, see .env.example
```

To confirm the file loaded, run [`/context all`](/docs/en/commands#all-commands) in a new session with [Remote Control](/docs/en/remote-control#check-connection-status) off. Look for `CLAUDE.md` in the **Memory files** list.

Notice that the typecheck line is only the command. Claude needs to know the command so it can check its own work as it goes. To have Claude Code run the typecheck itself and send Claude back to work when it fails, use a [`Stop` hook](#enforce-the-check-with-a-stop-hook).

You don't have to write the file from scratch:

* `/init` generates a starting version from your codebase. From there the work is mostly removing lines. The [memory guide](/docs/en/memory#write-effective-instructions) recommends staying under 200.
* `/doctor` suggests cuts for anything Claude can [already work out from the code](/docs/en/memory#my-claude-md-is-too-large).
* `/doctor prompt-audit` flags instructions that were written for older models, point at files that no longer exist, or [contradict each other](/docs/en/memory#audit-your-instruction-files).

Your personal preferences go in `CLAUDE.local.md` instead of `CLAUDE.md`, and you add that file to `.gitignore` so it stays out of the repo.

If your repo already has an `AGENTS.md`, Claude [reads it](/docs/en/memory#agents-md) until you add a `CLAUDE.md` or `CLAUDE.local.md`. To have Claude read both, [import `AGENTS.md`](/docs/en/memory#share-one-file-with-other-coding-tools) into the file you add.

> [!NOTE]
>
> If Claude keeps ignoring a line that *is* in `CLAUDE.md`, adding IMPORTANT probably won't fix it. Either the file has grown long enough that the line gets lost, or the line is a rule that can't have exceptions, in which case it belongs in a [hook](#enforce-the-rules-that-cant-have-exceptions).

### Scope rules to one part of the codebase

If a rule only matters in one part of the codebase, put it in [`.claude/rules/`](/docs/en/memory#path-specific-rules) with a `paths:` filter so it only loads when Claude is actually working there. For example, this `.claude/rules/api.md` loads for TypeScript files under `src/api/`:

```markdown .claude/rules/api.md theme={null}
---
paths:
  - "src/api/**/*.ts"
---
- Validate request bodies with the zod schemas in src/api/schemas/, don't hand-roll checks
- Every new endpoint needs an entry in openapi.yaml, CI fails without it
```

### Put team procedures in skills

A more capable model knows more about engineering, but not how *your* team does a release, what your incident runbook says, or how you want API docs written. That kind of knowledge goes in a [skill](/docs/en/skills): a procedure or a piece of team knowledge saved at `.claude/skills/<name>/SKILL.md`.

Skills are also lighter on context than `CLAUDE.md` for this kind of thing. For a skill Claude can start on its own, it sees the name and description in every session, but only [reads the full file](/docs/en/skills#skill-content-lifecycle) when the task calls for it. A long release procedure sitting in a skill doesn't weigh on your unrelated bug fix the way it would in `CLAUDE.md`.

> [!NOTE]
>
> The `CLAUDE.md` rule applies to skills too: only write down what Claude can't find on its own.

For a workflow with side effects, like actually cutting that release, add `disable-model-invocation: true`. Claude then [can't start the skill on its own](/docs/en/skills#control-who-invokes-a-skill), and it only runs when you type `/release` yourself. Saved as `.claude/skills/release/SKILL.md`, it could look like this:

```markdown .claude/skills/release/SKILL.md theme={null}
---
name: release
description: Cut a new release. Bumps the version, writes the changelog entry, tags it and pushes the tag so CI can publish.
disable-model-invocation: true
---
1. Make sure you're on main with a clean tree. If not, stop and ask.
2. Run `pnpm changeset version` and commit the result.
3. Summarize the PRs merged since the last tag into CHANGELOG.md, one line each, user-facing changes only.
4. Tag `v<new version>` and push the tag. CI publishes from there, never publish from your machine.
```

### Connect the tools Claude needs

Some of what Claude can't see lives in another system entirely, like your issue tracker or your error dashboard. If that system has a CLI, that's usually the easiest way in. With `gh` installed and signed in, for example, Claude will open pull requests and read review comments without any explanation from you. For a CLI it hasn't seen before, pointing it at `--help` is enough.

For systems without a CLI, there's [MCP](/docs/en/mcp). You add a server from your shell:

```bash theme={null}
claude mcp add --transport http notion https://mcp.notion.com/mcp
```

To see the server, run `/mcp` in a new session in the project where you added it. Each connected server adds its tool names and instructions to the context, so it's worth [turning off the ones you don't need](/docs/en/mcp#disable-a-server-without-removing-it) in the `/mcp` panel.

And if you work in a typed language, a [code intelligence plugin](/docs/en/plugins/code-intelligence) lets Claude jump straight to a definition instead of reading through many files to find it.

## Give Claude a check to run

Claude stops when the work looks done. If it has nothing to run that tells it whether the work actually *is* done, "looks done" is all it has to go on. In practice that makes you the test suite, and every mistake sits there until you happen to notice it.

If you give it something that comes back pass or fail, Claude can close that loop itself. It makes the change, runs the check, and if something broke it reads the output and fixes it before running the check again.

> [!TIP]
>
> Give Claude something it can run that comes back pass or fail. Once it has that, it can keep going on its own and you don't have to watch.

The check can be almost anything, as long as Claude can read the result:

* A test file
* A build's exit code
* A linter
* A script that diffs output against a fixture
* A [browser screenshot](/docs/en/chrome) next to the mockup

If your repo already has one of these, the single most useful line in your `CLAUDE.md` is the command that runs it.

How strict you make the check is up to you. The options go from Claude deciding for itself all the way to Claude Code enforcing it:

* In the prompt: `run the auth tests after, and keep going until they pass`. Claude decides for itself when it's satisfied. This works for any task, today, with no setup.
* As a goal: [`/goal all tests in tests/auth pass and lint is clean`](/docs/en/goal) sets a condition that a separate model checks against the conversation after every turn, and Claude keeps going until it's met. You rarely need this in the session yourself. It matters for long background runs, where Claude sometimes ends a turn with a progress summary while items are still open, and the goal sends it back.
* As a Stop hook: a [`Stop` hook](/docs/en/hooks#stop) runs your script whenever Claude tries to end its turn, and sends Claude back to work if the script exits with code 2. This one is enforced by Claude Code (the harness), with exceptions such as the [block limit](/docs/en/hooks#stop-input) and [structured output that matches your schema](/docs/en/hooks#stop-decision-control). There's an [example further down](#enforce-the-check-with-a-stop-hook).
* By someone who didn't write the code: in the terminal, [`/code-review`](/docs/en/code-review-local) reviews the diff in a fresh subagent that hasn't seen your conversation.

Whichever option you use, ask Claude for *evidence*: the command it ran and its output, or the screenshot. "All tests pass" on its own tells you very little, and reading the output is faster than rerunning the check yourself. For a session you weren't watching, it's also the only evidence you have.

> [!TIP]
>
> Once Claude says it's done, you can also run [`/verify`](/docs/en/skills#run-and-verify-your-app) in the session, which has Claude build and run the app and look at the result. That catches the kind of problem that tests and typechecks miss.

### Review against your spec

If you'd rather have the review check the work against your plan than hunt for bugs in general, write the review prompt yourself:

```text theme={null}
use a subagent to review the rate limiter diff against SPEC.md, check every requirement is implemented and the listed edge cases have tests, report gaps that affect correctness and skip style
```

> [!NOTE]
>
> Don't drop the `skip style` part of that prompt. A reviewer that's asked to find problems will always find *something*. If you fix every finding, you end up with extra abstraction layers and tests for cases that can't happen.

### Enforce the check with a Stop hook

The `Stop` hook version of the typecheck rule is a few lines in `.claude/settings.json`. Exit code 2 is what blocks the stop. Whatever the command prints to stderr goes back to Claude as the reason it can't finish yet, which is why the compiler output is redirected there:

```json .claude/settings.json theme={null}
{
  "hooks": {
    "Stop": [
      {
        "hooks": [
          { "type": "command", "command": "pnpm tsc --noEmit 1>&2 || exit 2" }
        ]
      }
    ]
  }
}
```

To see it work, introduce a type error in your code, then ask Claude a question. Instead of finishing, Claude receives the compiler errors and keeps going until `tsc` passes. If the hook blocks [eight stops in a row](/docs/en/hooks#stop-input) with no tool call between them, Claude Code overrides the next block and ends the turn. To raise the cap, set [`CLAUDE_CODE_STOP_HOOK_BLOCK_CAP`](/docs/en/env-vars).

## Enforce the rules that can't have exceptions

> [!TIP]
>
> For a rule you don't want left to Claude's judgment, use a hook, a deny rule, or a managed setting. `CLAUDE.md` is for guidelines, and Claude is allowed to decide a guideline doesn't apply.

Take three rules you might have in `CLAUDE.md` today: `Never read .env`, `Always run the formatter after editing`, `Don't touch the migrations folder`. Claude will follow these almost every time. For the few rules where "almost" isn't good enough, move them into configuration that Claude Code (the harness) applies itself.

### Enforce steps with hooks

[Hooks](/docs/en/hooks-guide) run something of yours at fixed points in Claude's loop: before or after a tool call, when Claude tries to stop, when a session starts, and so on. That something can be:

* A shell command (the usual case)
* A POST to an HTTP endpoint
* A tool call on one of your MCP servers
* A [`prompt` or `agent` hook](/docs/en/hooks#hook-handler-fields), which lets a model decide

A `prompt` or `agent` hook asks *another model* to decide, so it isn't deterministic either. To enforce a rule, use a `command`, `http`, or `mcp_tool` hook. On events such as `PreToolUse`, add [`onFailure: "block"`](/docs/en/hooks#block-the-action-when-a-hook-fails) to that hook so a crash or timeout also stops the action. For a hook that scans commits for secrets, say, you'd rather block the commit than let it through unscanned while the scanner is down.

Here's the formatter rule as a `PostToolUse` hook. Claude Code runs it after every `Edit` or `Write` call:

```json .claude/settings.json theme={null}
{
  "hooks": {
    "PostToolUse": [
      {
        "matcher": "Edit|Write",
        "hooks": [
          { "type": "command", "command": "f=$(jq -r '.tool_input.file_path') && npx prettier --write --ignore-unknown \"$f\"" }
        ]
      }
    ]
  }
}
```

To check the hook, ask Claude to use the `Edit` tool to add a badly indented line to a file that Prettier formats. The saved file comes back with the indentation fixed. The hook only fires on the [tools in its `matcher` field](/docs/en/hooks-guide#filter-hooks-with-matchers), so it doesn't run when Claude edits a file with the `Bash` tool.

The migrations rule becomes a [`PreToolUse` hook](/docs/en/hooks-guide#block-edits-to-protected-files) that exits with code 2 for paths under `migrations/`. Ask Claude to `write a hook that blocks edits to the migrations folder`, then check `/hooks`. To block edits by some shell commands too, add an [`Edit(./migrations/**)` deny rule](/docs/en/permissions#what-read-and-edit-rules-cover). Don't overdo it, though: a hook is for a rule with *zero* exceptions, and `Prefer named exports` has plenty, so that one stays in `CLAUDE.md`.

### Limit access with permission rules and the sandbox

[Permission rules](/docs/en/permissions) decide what Claude is allowed to run, read, and fetch. `deny` rules hold in every permission mode, including auto and `bypassPermissions`, which is exactly why the `.env` rule belongs there:

```json .claude/settings.json theme={null}
{
  "permissions": {
    "allow": ["Bash(pnpm tsc --noEmit)"],
    "ask": ["Bash(git push *)"],
    "deny": ["Read(./.env)", "Read(./.env.local)", "Read(./secrets/**)"]
  }
}
```

To check the `deny` rules, ask Claude to open `.env` with the `Read` tool. Claude Code blocks the call.

Rules match tool calls, not intent, so it's worth knowing where the edges are:

* Claude Code also applies the `Read` rule to [some Bash commands](/docs/en/permissions#what-read-and-edit-rules-cover), such as `cat .env`.
* The rule doesn't apply to a script that opens the file.
* A `WebFetch` deny rule for a domain does nothing about `curl` to that same domain, unless the sandbox is on.

For an OS-level limit on filesystem or network access, turn on the [sandbox](/docs/en/sandboxing) with `/sandbox` in a session. It limits Claude's shell commands on macOS, Linux, and WSL2 and [picks up your `Read` deny rules and `WebFetch(domain:...)` rules](/docs/en/sandboxing#permission-rules) too. The sandbox [isn't a security boundary](/docs/en/sandboxing), so to limit what Claude Code itself can reach, run it in a [container or virtual machine](/docs/en/sandbox-environments).

By default Claude can still ask to retry a blocked command outside the sandbox, and that request goes through the normal permission flow. [Strict sandbox mode](/docs/en/sandbox-setup#turn-off-the-retry-with-strict-sandbox-mode), in the `/sandbox` **Overrides** tab, turns that retry off.

> [!WARNING]
>
> Auto mode is a classifier model that judges actions. It's good at that, but like any judgment call it can be wrong. You can also tune what it treats as risky, and your org can turn it off entirely, so your "never" rules belong in deny rules or hooks.

### Choose who a rule applies to

Where a rule lives decides who it applies to:

* `.claude/settings.local.json` and `~/.claude/settings.json` are yours alone. When you select **Yes, and don't ask again** for a command, Claude Code saves that rule to the local file.
* `.claude/settings.json` and the hooks in it belong to the repo. Once you commit them, they apply to everyone who works in the repo. Its deny rules apply right away. Its `allow` rules wait until each person accepts the [trust dialog](/docs/en/permissions#what-runs-before-you-trust-a-folder) for that folder, and [workspace trust](/docs/en/hooks#workspace-trust) also decides when its hooks start running on their machine.
* [Managed settings](/docs/en/managed-settings) belong to the organization. They come from the admin console, MDM, or a `managed-settings.json` file, and they're the place for a security team's policy. For their limits, see [What a developer can change](/docs/en/managed-settings#what-a-developer-can-change). If you are the person who sets them, see [Set up Claude Code for your organization](/docs/en/admin-setup).

Whatever the scope, keep the enforced set small. Every hook and deny rule will occasionally fire when it shouldn't, and someone has to maintain each one. If you ever find yourself at forty of them, most are probably preferences that Claude could have weighed on its own.

## Change a default

> [!TIP]
>
> The defaults are good enough to leave alone until a task costs more time, tokens, or interruptions than it should. When that happens, run `/usage` in the session to see where it went.

A new session already makes a handful of decisions for you:

* Interactive terminal and VS Code sessions start in auto mode.
* It runs [Claude Opus at medium effort](/docs/en/model-config#default-model-setting) on most plans and providers.
* It decides whether to delegate work to subagents.
* It compacts the conversation as it grows.

Most of the time you never think about these. When a task does cost more than it should, one of these four is usually why.

### Change the permission mode

Both ends of the permission range have a cost:

* **Manual mode**: you approve most edits and commands yourself. Safe, but after the tenth prompt you start approving without reading, and nothing moves while you're away from the keyboard.
* **`bypassPermissions`**: [skips most permission prompts and safety checks](/docs/en/permission-modes#skip-all-checks-with-bypasspermissions-mode), which only makes sense in an isolated container or VM.

[Auto mode](/docs/en/permission-modes#eliminate-prompts-with-auto-mode) sits between the two, and it's what interactive terminal and VS Code sessions [start in](/docs/en/permission-modes#which-mode-a-session-starts-in). Claude works without stopping for routine approvals, and a classifier model checks actions in [a fixed order](/docs/en/permission-modes#how-the-classifier-evaluates-actions) before they run. It concentrates on [the things you'd want a person to stop](/docs/en/permission-modes#what-the-classifier-blocks-by-default):

* `curl | bash`
* Production deploys and migrations
* Force pushes over other people's work
* Sensitive data sent to external endpoints
* Actions that look driven by content Claude read rather than by you

When auto mode blocks an action, the action shows up under **Recently blocked** in `/permissions`, where you can [approve the action so Claude may retry](/docs/en/auto-mode-config#review-denials). After [three blocks in a row](/docs/en/permission-modes#when-auto-mode-falls-back) (or twenty in total), auto mode pauses and goes back to asking you.

The sandbox still confines the [shell commands it wraps](/docs/en/sandbox-reference#what-runs-outside-the-sandbox).

> [!NOTE]
>
> You can also say `don't push until I've reviewed` in the conversation, and the classifier [treats that as a block signal](/docs/en/permission-modes#boundaries-you-state-in-conversation). It's still a model reading the transcript, and the sentence can get lost when the conversation compacts, so anything that matters belongs in a deny rule.

The opposite problem is the classifier repeatedly stopping something that's routine in your setup. Rather than approving it manually every time, add it to `autoMode.allow` or describe your trusted infrastructure in the [auto mode configuration](/docs/en/auto-mode-config). It's plain English rather than patterns, and [`/auto-mode-setup`](/docs/en/auto-mode-config#generate-environment-entries) can draft the `environment` part for you from your project and recent sessions:

```json ~/.claude/settings.json theme={null}
{
  "autoMode": {
    "environment": [
      "$defaults",
      "Source control: github.com/example-org and every repo under it",
      "Trusted internal domains: *.internal.example.com"
    ],
    "allow": [
      "$defaults",
      "Deploying to the staging namespace is fine, it's isolated from production and resets nightly"
    ]
  }
}
```

> [!WARNING]
>
> Keep `"$defaults"` in every list you set, because without it your entries [can replace](/docs/en/auto-mode-config#override-the-block-and-allow-rules) that list's built-in rules instead of adding to them.
>
> The `autoMode` block also has to live in `~/.claude/settings.json` rather than the project, because the classifier ignores `autoMode` in project settings.

If you'd rather see an edit or command before it happens, `Shift+Tab` in the session cycles through the permission modes, Manual included, or start with `claude --permission-mode manual` from your shell. If Manual then asks too often, `/fewer-permission-prompts` scans your recent transcripts for common read-only Bash and MCP calls and adds them to an allowlist in `.claude/settings.json`.

### Change the model and effort

[Effort](/docs/en/model-config#adjust-effort-level) is the main control for how long Claude thinks. On most plans and providers, the [default Opus](/docs/en/model-config#default-model-setting) runs at `medium`, which is plenty for everyday feature work with a clear scope. The times you'd move it, with `/effort` in the session:

* Raise it with `/effort high` or `/effort xhigh` when getting it right depends on cases that are quick to overlook. Think of a bug in code you didn't write, a flaky test, or a schema change where Claude has to find every reader of the old shape. Claude then checks more edge cases and verifies more of its work before answering, which is where the extra time and tokens go.
* Lower it with `/effort low` when you're going back and forth quickly and reviewing each result anyway: brainstorming, a first sketch, a rename across a few files. Claude gets you a starting point sooner, and since you're steering every step, the extra deliberation wouldn't have changed much besides the wait.
* Save `max` for a hard problem you want Claude to work through without you, like hunting for a security vulnerability. On ordinary tasks it tends to overthink, so the answer costs more and may be no better than `high` would have given you.
* When only the next message needs it, like one tricky question in the middle of otherwise routine work, put [`ultrathink`](/docs/en/model-config#use-ultrathink-for-one-off-deep-reasoning) in that prompt instead of changing the setting.

For the model itself, the default Opus handles most coding well and Sonnet costs less on routine work. To use [Claude Fable 5.2](/docs/en/model-config#work-with-fable), run `/model fable`. Haiku is a good fit for subagents doing simple jobs.

### Know what subagents cost

Claude can delegate work to [subagents](/docs/en/sub-agents):

* It can send broad codebase searches to the built-in Explore agent.
* It can [fork](/docs/en/sub-agents#fork-the-current-conversation) side tasks while fork mode is on (the default).
* The subagents it starts run in the background by default, so your main conversation keeps moving.

If Claude does the work itself and you wanted a subagent, ask for one in your prompt.

Subagents pay off in these situations:

* Running independent pieces of work at the same time, so the whole task finishes sooner
* Keeping long output, like a full test run or a wide search, out of your main conversation, where it would otherwise ride along for the rest of the session
* Getting a reviewer that hasn't seen how the code was written
* Giving a task fewer tools than the main session has, like a reviewer that can read but not edit

What they cost you is mostly tokens, since every subagent sends its own requests and they count against the same usage as your main conversation. Sometimes it's time as well: a fresh subagent first has to gather context your conversation already had, so it can end up *slower* than doing the task where you are.

And by default it's the same model (or a smaller one) on the same task. You get parallelism or a fresh pair of eyes out of it, but not a smarter answer.

To spend less on them:

* Set [`model: haiku`](/docs/en/sub-agents#choose-a-model) in a subagent's definition if its work is simple, like collecting the files that import a module or checking links in the docs. That kind of job doesn't need the bigger model, and Haiku costs a lot less per request.
* Ask for short summaries back, so twenty results don't fill your context anyway.
* Give a custom subagent in `.claude/agents/` only `tools: Read, Grep, Glob`. Now it's a reviewer that can't edit anything, and that limit is enforced by Claude Code rather than requested in a prompt.

That reviewer is one short file, `.claude/agents/reviewer.md`:

```markdown .claude/agents/reviewer.md theme={null}
---
name: reviewer
description: Reviews changed files against the spec they were built from. Use after implementing a feature, before opening the PR.
tools: Read, Grep, Glob
---
You're reviewing code you didn't write. Compare the changed files against the spec you're given,
check that every requirement is implemented and the listed edge cases have tests,
and report only the gaps that affect correctness. Skip style.
```

Ask Claude to `have the reviewer compare the rate limiter against SPEC.md` and the gaps come back into your session, where Claude can fix them.

### Keep cost and context down

Long sessions cost more because old context keeps counting toward your usage. For example, if you fix a bug and then start an unrelated feature in the same session, Claude re-reads the conversation about the bug fix on every turn. By default on most current models, [auto-compaction](/docs/en/model-config#compaction-near-400k-on-a-1m-model) summarizes the session's history once your context nears 400K tokens, but your usage can climb a lot before then.

[`/usage`](/docs/en/costs) is the first place to look. On Pro, Max, Ultra, Team, and Enterprise it breaks your usage down by skill, subagent, plugin, and MCP server. It also flags patterns like long context or frequent [prompt cache](/docs/en/prompt-caching) misses once one of them passes 10% of your usage. From there, the usual fixes:

* `/clear` between unrelated tasks, so the next task doesn't keep paying for the previous one's history. In the terminal, `/clear oauth-migration` names the session you're leaving, so you can find it in `/resume` later.
* `/compact` with a focus, like `/compact keep the API changes and the test commands`. On a long session `/compact` is itself a big request, since it reads the whole conversation to summarize it, and even more so once the cache has expired.
* Keep an eye on background work: a `/loop`, a goal's check after every turn, and Claude's own subagents all keep sending requests while you aren't typing.

> [!NOTE]
>
> Re-reading old context is [discounted](/docs/en/costs#why-usage-climbs-in-a-long-session) while the prompt cache is warm and full price once it expires. The cache lasts about an hour on a subscription and five minutes on an API key, cloud provider, or usage credits. Subagents get five minutes unless you change it.
>
> On the one-hour cache, Claude Code can [compact an idle session](/docs/en/settings-reference#idlecompaction) that holds about 200K tokens or more, so you continue from a summary. If you don't need the history at all, a fresh session still costs less.

## Steer the session

> [!TIP]
>
> Watch the first minute, press `Esc` the moment Claude drifts, and after two failed corrections run `/clear` and write a better prompt instead of a third.

No amount of configuration replaces watching the first minute and stepping in when Claude heads somewhere you didn't intend. There are only a few controls for that, and they're worth knowing by heart:

* `Esc` stops Claude's current turn and keeps everything up to that point, so you can redirect. To stop background subagents in the terminal, use their [stop shortcut](/docs/en/interactive-mode#general-controls).
* In a local terminal session, `/rewind`, or `Esc` twice on an empty prompt, opens the [rewind menu](/docs/en/checkpointing#rewind-and-summarize). There you roll the code, the conversation, or both back to an earlier prompt. That makes it low-risk to try the bolder approach first and rewind if it doesn't work out. The same menu can also summarize part of the conversation when it has gone stale.
* `/clear` starts over. If you've corrected the same thing twice and it's still wrong, a third correction mostly adds to a conversation that already contains two failed attempts for Claude to keep re-reading. `/clear` plus one new prompt that folds in what you learned works better almost every time.

> [!WARNING]
>
> Checkpoints cover the files Claude edited with its own file tools in your main conversation, so a file that only a Bash command touched [isn't restored](/docs/en/checkpointing#bash-command-changes-not-tracked). They work alongside git rather than replacing it.

Two smaller ones: [`/btw`](/docs/en/interactive-mode#side-questions-with-%2Fbtw) answers a quick question without adding anything to the history. For work that spans several days, `/rename oauth-migration` in the session names it, so that [`claude --resume oauth-migration`](/docs/en/sessions#resume-by-session-id-or-name) from your shell picks it back up later. `claude --continue` resumes the most recent one.

## Let Claude run without you

> [!TIP]
>
> Before a run goes unattended, make sure it knows what done looks like, can check its own work, and can only touch what it should. Give it a cap on turns or spend, and have a person approve the result at the end.

Everything on this page matters a little more once you're not around to catch mistakes. While you're watching, Claude missing some piece of context isn't a big deal: you notice within a message or two and tell it. In a run you started before going to bed, nobody tells it, and you find out the next morning that it spent the whole night building on the wrong assumption.

Before you leave a task running on its own, it's worth going through these five questions with that specific task in mind:

1. Does it know what done looks like? A goal condition, a spec file, or a failing test it has to turn green.
2. Can it check its own work? The test suite, a `Stop` hook, some kind of review step.
3. What's it allowed to touch? Permission rules, `dontAsk`, a [container or VM](/docs/en/sandbox-environments), a worktree, the one branch it may push to.
4. What stops it? `--max-turns` or `--max-budget-usd` with [`-p`](/docs/en/headless), a [spend limit](/docs/en/costs).
5. Where does the result go, and who signs off? A PR, a comment, or a summary, and then a person approving the merge, the deploy, or anything else you can't take back.

### Run Claude from a script

[`claude -p "prompt"`](/docs/en/headless) runs once and exits, which is how Claude Code ends up in CI jobs, git hooks, and shell loops.

In a script you'll almost always want a few more flags:

* [`--bare`](/docs/en/headless#start-faster-with-bare-mode) skips your hooks, skills, MCP servers, and `CLAUDE.md` files from the repo and your home directory. Set `ANTHROPIC_API_KEY`, pass an [`apiKeyHelper`](/docs/en/settings-reference#apikeyhelper) in the `--settings` file, or use your cloud provider's credentials, because bare mode doesn't use your claude.ai login.
* `--append-system-prompt`, `--mcp-config`, and `--settings` explicitly pass in what the run *does* need. Hooks you pass with `--settings` [don't run under `--bare`](/docs/en/headless#start-faster-with-bare-mode), so don't use `--bare` for a run that needs them.
* `--allowedTools` pre-approves its tools, and [`--permission-mode dontAsk`](/docs/en/permission-modes#allow-only-pre-approved-tools-with-dontask-mode) refuses most other calls that would have prompted.
* `--output-format json` gives you a single result object to parse, and `stream-json` with `--verbose` streams events as they happen.

Put together, that looks like this:

```bash theme={null}
for file in $(cat files.txt); do
  claude --bare -p "Migrate $file to the new logger API and commit. Reply OK or FAIL." \
    --allowedTools "Read,Edit,Bash(git add *),Bash(git commit *)" \
    --permission-mode dontAsk \
    --max-turns 20
done
```

When a run finishes, Claude replies `OK` or `FAIL`, and a run that hits the turn limit exits with an error instead. Try it on three files first, see what goes wrong, fix the prompt, then run the rest.

Auto mode works with `-p` too if you pass `--permission-mode auto`. In a non-interactive run, a classifier block denies that one action and Claude carries on, and repeated blocks don't pause the run the way they do in a terminal. Read [how the thresholds apply there](/docs/en/permission-modes#repeated-block-thresholds) before you rely on it.

### Start runs on a schedule or an event

Something has to start a run: you, a timer, or an event like a failed CI check or a new PR.

Inside an open session that's [`/loop`](/docs/en/scheduled-tasks#run-a-prompt-repeatedly-with-%2Floop), which repeats a prompt on an interval:

```text theme={null}
/loop 15m check CI on this branch, and if it's red pull the failing job's log, fix it and push
```

Each run is another turn in the same session, so don't leave one going in a long conversation.

For anything that should happen while your laptop is closed, [`/schedule`](/docs/en/routines#create-from-the-cli) in the CLI sets up a [cloud scheduled task](/docs/en/routines) that runs on a timer. It needs a claude.ai login rather than an API key. You can add a GitHub-event trigger by asking Claude, or an API trigger at [claude.ai/code/routines](https://claude.ai/code/routines).

> [!WARNING]
>
> Before you leave a cloud scheduled task running, protect `main` with a [GitHub branch rule the task can't bypass](/docs/en/routines#repositories-and-branch-permissions). And watch the first few runs of anything new before trusting it unattended.

### Run sessions in parallel

When you have separate pieces of work going at once, give each its own checkout so the edits can't collide. [`claude -w feature-auth`](/docs/en/worktrees#start-claude-in-a-worktree) starts a session in a new worktree, and the desktop app does the same when you [turn on the **Worktree** option](/docs/en/desktop#run-a-session-in-its-own-worktree). Each Anthropic-hosted [cloud session](/docs/en/claude-code-on-the-web) gets its own checkout.

A worktree is a fresh checkout, which means gitignored files like `.env` aren't there and dependencies aren't installed. For the first, list the gitignored files you need in a [`.worktreeinclude`](/docs/en/worktrees#copy-gitignored-files-into-worktrees) at the repo root (same syntax as `.gitignore`) and Claude Code copies them into every worktree it creates:

```text .worktreeinclude theme={null}
.env
.env.local
config/dev-credentials.json
```

Keep the list to small files, since `node_modules` in there would mean a full copy per worktree. For dependencies, keep the install command in `CLAUDE.md` so Claude can run it in a new checkout.

You rarely have to clean any of this up yourself:

* When you exit an unnamed worktree session, Claude Code [can remove a worktree it created with git](/docs/en/worktrees#clean-up-worktrees) if `git status` is clean and there are no new commits. Otherwise, or if you named the session with [`-n` or `/rename`](/docs/en/sessions#name-your-sessions), Claude Code asks first.
* Subagent and background-session worktrees that get left behind [can be removed automatically](/docs/en/worktrees#clean-up-subagent-and-background-session-worktrees) once they're older than `cleanupPeriodDays` and hold no work.

> [!NOTE]
>
> A `claude -p --worktree` run is one you clean up yourself, since it exits without asking. Remove those with `git worktree remove <path>`, and if git refuses because the worktree is locked, `git worktree unlock <path>` first.

For one big mechanical change across many files, [`/batch migrate every handler to the v2 response helpers`](/docs/en/commands#all-commands) splits the work into 5 to 30 units and shows you the plan. Once you approve it, each unit gets its own worktree and opens a PR or reports what happened. From your shell, [`claude agents`](/docs/en/agent-view) (still a research preview) gives you one screen for your background sessions.

A second session also works as an independent reviewer. One session writes the rate limiter, and another in the same checkout reviews `@src/middleware/rateLimiter.ts` without having watched it being written. Paste the reviewer's findings into the first session, or ask the reviewer to [send them](/docs/en/cross-session-messaging).

## What you can stop doing

Every one of these was good advice when it was written. Most were workarounds for something the model couldn't reliably do yet, and the models have since caught up. If a few are still habits, here's why it's safe to drop them.

| The old advice | Why it's gone |
| :- | :- |
| The context window is your main constraint, manage it aggressively | [Compaction](/docs/en/model-config#compaction-near-400k-on-a-1m-model) happens automatically, near 400K tokens on most current models, so running out is rare. `/clear` between tasks is still worth doing, because a focused context gets you better answers and costs less. |
| Add IMPORTANT or ALL CAPS to instructions Claude keeps missing | Older models sometimes needed the emphasis. Current ones follow a plainly worded line, and piling on emphasis mostly makes Claude over-apply the rule. If it's a rule that can't bend, turn it into a hook or a deny rule. If the line is getting lost in a long file, the file needs to be shorter. |
| Use subagents to protect your context window | Running out of context is rarely the problem anymore. Subagents are still great for parallel work, keeping noisy output out of your way, and independent review, but each of those costs extra tokens. |
| Delegate to a subagent for a better answer | Handing the same task to a subagent doesn't make the answer any better. A fresh reviewer does help, because it hasn't seen your reasoning, which is a different thing from delegating. |
| `think hard`, `think harder`, `be thorough` in the prompt | Effort is the control for that. Those phrases are ordinary prompt text that nudges Claude within its effort setting rather than keywords that raise it. `ultrathink` still works: it asks for deeper reasoning on that single turn without touching your effort setting. |
| Tell Claude to keep going, loop until done, don't be lazy | Current models usually continue through an agreed task without being told. Giving Claude a check to pass is different, and still worth doing. If a run does stop short, say `continue`, and for runs nobody's watching, [`/goal`](/docs/en/goal) or a [`Stop` hook](#enforce-the-check-with-a-stop-hook) can send Claude back to work. |
| Describe your architecture and file layout in `CLAUDE.md` | Claude reads the repo itself. Only write down what isn't in there. |

If any other advice on this page ever starts to feel like busywork, that's probably a sign it belongs in this table too.

## Related resources

* [How Claude Code works](/docs/en/how-claude-code-works): the loop, the tools, and what loads at startup
* [Explore the context window](/docs/en/context-window): what uses space in a session and when it loads
* [Extend Claude Code](/docs/en/features-overview): the choice between skills, hooks, MCP, subagents, and plugins
* [Choose a permission mode](/docs/en/permission-modes) and [Configure permissions](/docs/en/permissions)
* [Manage costs effectively](/docs/en/costs)
* [Run Claude Code programmatically](/docs/en/headless) and [Automate work with cloud scheduled tasks](/docs/en/routines)
* For team leads and admins: [Set up Claude Code for your organization](/docs/en/admin-setup)