# Claude Code changelog
Source: https://code.claude.com/docs/en/changelog

Release notes for Claude Code, including new features, improvements, and bug fixes by version.

This page is generated from the [CHANGELOG.md on GitHub](https://github.com/anthropics/claude-code/blob/main/CHANGELOG.md). Longer releases are grouped by type of change, with long lists of improvements and bug fixes collapsed.

Run `claude --version` to check your installed version.

**2.1.361**

January 6, 2027

**Added**

* Added an undo to the `/rewind` menu: right after a rewind, it can bring back the messages and files you rewound
* Added a monthly spend limit for the whole organization to the Claude apps gateway; once it's reached, Claude stops for everyone. Log events say when it, or a group's shared budget, is nearly used up
* Added the `WriteToRepository` permission rule for the macOS sandbox, to ask before or deny what commands write to GitHub, GitLab, Bitbucket, Gitea and Forgejo, as in `WriteToRepository(*, visibility:public)` for public repositories
* Added an option to restore a backup from the dialog that appears when `~/.claude.json` is damaged
* Added a `/config` option for `isolatePeerMachines`, which asks you before Claude messages your sessions on other computers, and a way to stop its prompt for the current session
* Added a way to read messages from before a compaction outside fullscreen: press `o` in the ctrl+o transcript
* Added `/plugin errors` to open the Errors tab directly, with advice to sign in and restart when git can't sign in to install a plugin marketplace
* Added a warning when moving or renaming the project folder makes settings such as its hooks stop applying, with the `/cd` command that restores them
* Added `/usage-credits` in the terminal to ask a Claude apps gateway admin for a higher spend limit
* Added a "don't ask again" option to the terminal prompt for entering a git worktree outside `.claude/worktrees/`
* Added a `crossSessionLoopGuard` setting and `/config` option to let long exchanges, bursts, and repeats of messages between your sessions through
* Added background MCP tasks to `claude remote-control` sessions, so Claude is told when an MCP server's task finishes
* Added a start-up warning when a `--worktree` session can't run the hooks of a git-ignored or untracked `.claude/settings.json`
* Added a check for mistyped hosts in sandbox site lists and `domain:` rules: `claude doctor` lists them and `/doctor` offers to fix them
* Added a notice when `opusplan` plans with Sonnet, as it does in conversations past 200K tokens and where Opus isn't allowed
* Added `CLAUDE_CODE_CROSS_SESSION_LOOP_GUARD` to change the limit on long exchanges between sessions in a cloud environment
* \[VSCode] Added an Open Diff Before Edit setting for the new look: turn it off to review Claude's edits in the permission request instead of in a diff tab
* \[VSCode] Added waiting loops and scheduled prompts to the agent map (`/tasks`), with a button to stop each one
* \[VSCode] Added the `claudeCode.expandByDefault` setting to start commands and thinking expanded in the new look (anthropics/claude-code#118893)
* \[VSCode] Added a `claudeCode.showSelectionActions` setting to turn off the Quote and Side question popup on selected text in the new look (anthropics/claude-code#117474)

**Changed**

* Changed Claude's `git push` to use `push.default=simple` when yours is `upstream`, so a branch that tracks `main` isn't pushed there by accident. To update `main`, ask for it by name
* Changed `PermissionRequest` hooks to answer only for ask rules and `PreToolUse` hooks from their own settings level or below; otherwise you're asked, or `claude -p` refuses
* Changed `claude install` on Linux, Windows and macOS to add `~/.local/share/claude/bin` to `PATH`, so `claude` works in a new terminal; set `CLAUDE_CODE_INSTALL_SKIP_PATH=1` to opt out
* Changed the macOS sandbox: `mv`, `rmdir` and saves by rename now fail in a writable folder that is denied for reading; add it to `sandbox.filesystem.allowRead` to allow them
* Changed Claude Code to switch to the fallback model at once when a safeguard flags a message, in most cases, instead of first asking the same model again. Without a fallback, the turn ends
* Changed a deny rule on `ExitWorktree` alone to no longer keep Claude within `.claude/worktrees/`, except in Claude Desktop; deny `EnterWorktree` too for that
* Changed a shorter `cleanupPeriodDays` in a project's settings to no longer shorten how long other projects' sessions are kept; to shorten it for all projects, set it in `~/.claude/settings.json`
* Changed auto mode in the terminal: after 4 idle minutes at a symlink write's prompt, Claude does the rest first, then asks again. `CLAUDE_CODE_DISABLE_AWAY_TIMEOUT=1` turns this off
* Changed `EnterWorktree` to apply the worktree's `permissions.deny` rules on entry and name all but edit rules. On Windows, a Bash deny there turns PowerShell off
* Changed `--worktree` sessions to keep the `permissions.deny` rules and most `permissions.ask` rules of a git-ignored or untracked `.claude/settings.json`
* Changed resumed sessions to keep the deny and ask permission rules that were set for that session alone
* Changed running background agents that you stop with `x`, Ctrl+X Ctrl+K or a task's Stop button: once you send another message, Claude can resume them instead of starting over
* Changed `claude -p` to list the sites that the sandbox blocked in `permission_denials`
* Changed `crossSessionInbound` and `isolatePeerMachines`: managed settings and `--settings` now override a repository's shared value, and `.claude/settings.local.json` can set it aside
* Changed skills and commands from added folders whose names look like an MCP prompt's to run as `<folder>:<name>`
* Changed sessions with a copied config folder, as on self-hosted runners: some plugins' pre-approved tools may turn off, with a warning, until the plugin is updated or reinstalled on the runner's host, and the runner is restarted
* Changed invisible characters to show as `U+` codes on Bedrock, Vertex AI, Foundry and gateways too; set `CLAUDE_CODE_SHOW_HIDDEN_CHARACTERS=0` to turn this off
* Changed sessions that you start on claude.ai and run on your own computer with `claude remote-control` to use auto mode when that is your computer's default and you pick no mode
* Changed the limit on exchanges between sessions on different computers from 10 round trips to 30 days, and added a choice of days in `/config`
* Changed "Always deliver" and "stop asking" for messages between your sessions to stay in effect after a switch to bypass mode, a `/cd` or a change to a folder's settings
* Changed a subfolder's `.claude/settings.local.json` to add its folders again when only your own settings turn on `blockReadsOutsideWorkingDirectories` or `blockWritesOutsideWorkingDirectories`
* Changed computer use to stay on when only your user settings turn on the sandbox's network filter
* Changed status lines and `@` suggestions in a pull request's worktree: with `--restricted`, without project settings or with managed-only hooks, status lines start in your own checkout, and `fileSuggestion` isn't used
* Changed the Artifact tool to refuse a publish through a symbolic link and tell Claude to retry from the real path, instead of asking on a card that remote sessions can't always approve
* Updated `/claude-api customer-zdr-eligibility` to tell platforms how their customers who aren't on the eligibility list can apply
* Updated the `claude-api` skill's OpenTelemetry guide for general availability, including sending traces to Amazon CloudWatch, Mixpanel and Raindrop
* \[VSCode] Changed the context usage indicator in the new look to show from the first reply; set `claudeCode.contextUsageThreshold` to 50 for the previous behavior (anthropics/claude-code#18456)
* \[VSCode] Changed a permission card's Details to show invisible characters as codes
* \[Claude Code on the web] Changed most new cloud sessions that Claude starts to use the same auto-compact window as your session (400K on auto, was 1M); use `/autocompact` to change it

**19 improvements**

* Improved startup time with `--continue`, `--resume`, `--dangerously-skip-permissions` and most other options: the prompt no longer waits for the model list to refresh
* Improved long tool calls on the Claude API to stream as they're written even where feature flags don't load, such as with telemetry off; set `CLAUDE_CODE_ENABLE_FINE_GRAINED_TOOL_STREAMING=0` to opt out
* Improved Microsoft Foundry: long file writes, edits and commands now show progress as Claude writes them. `CLAUDE_CODE_ENABLE_FINE_GRAINED_TOOL_STREAMING=0` turns this off
* Improved the Bash permission prompt to show the current folder for a chained command that begins with a recursive delete
* Improved saving skills to your Claude account from `/skills`: a skill can now have up to 2,000 files and 100 MB unpacked, instead of 200 files and 30 MB
* Improved `/sandbox` to say when files are open to commands, and to name login files that commands can read
* Improved scrolling in long conversations in fullscreen mode on Bedrock, Vertex and Foundry
* Improved image handling on Claude Platform on AWS and Claude Models on Google Cloud (Anthropic managed): large screenshots are sent at higher resolution, and on AWS long conversations keep more images
* Improved how Claude handles many messages from other sessions: it now finishes its current task and lets scheduled tasks start before answering them
* Improved the speed of `git commit` in the Linux sandbox
* Improved the speed of `/usage` and `/doctor` with many saved sessions
* Improved `/claude-api harness-audit` to find more real problems, and to flag fewer choices your team made on purpose
* Improved the prompt for a message held from another Claude session: it shows as much as fits, Ctrl+O shows more, and a key or click restarts the `dialogExpiry` wait
* Improved new artifact pages made with Claude Opus 5.5 and 5.6 to keep the colors you ask for in dark mode
* \[VSCode] Improved how sessions started through `claudeCode.claudeProcessWrapper` follow VS Code's telemetry setting
* \[VSCode] Improved how permission prompts show files that are edited through a symlink
* \[Remote Control] Improved permission notifications from the Claude mobile app: many that had no buttons, such as for very long commands, can now offer Review, which opens the request, and Deny
* \[Remote Control] Improved the Claude mobile app when a message can't reach your computer, such as when it's asleep: it now often says your message is saved, not that Claude didn't pick it up
* \[Claude Tag] Improved admin settings to show when a connector or API key has stopped working: it can now be marked "Needs sign-in" or "Not working"

**230 bug fixes**

* Fixed `claude purge` deleting other projects' data when given a link to the folder it's in
* Fixed files being lost when a `mv` or `cp` was refused and Claude's next command in the same response deleted or overwrote them
* Fixed Claude overwriting newer edits after `/rewind` in the terminal
* Fixed a subagent overwriting your changes to a file after a message woke it or its session moved to the background
* Fixed `claude agents` discarding a session's unpushed commits without a warning, if you had tried to remove its whole section before
* Fixed a subagent with its own worktree editing your main checkout when resumed after an API error, such as a gateway's or cloud provider's rate or spend limit
* Fixed `~/.claude.json` being silently lost after a run with `sudo`: Claude Code now moves the unreadable file to `~/.claude/backups` and says where
* Fixed being signed out when a command such as `claude mcp add` failed just as the login was being renewed
* Windows: Fixed most corruption of `~/.claude.json` when several sessions start at once while another program has the file open
* Fixed a case where a resumed subagent overwrote parts of a file it had never seen after the file changed on disk, with models such as Haiku 4.5. Lines already overwritten aren't restored
* Fixed a saved message sometimes being overwritten and lost when `~/.claude` or `CLAUDE_CONFIG_DIR` is on certain drives, such as a Windows drive used from WSL (regression in 2.1.349)
* Fixed Claude committing to your main checkout after the git worktree it was working in was deleted
* Fixed `/rewind` deleting a file that had been renamed only in capital letters, on macOS and Windows (anthropics/claude-code#102206)
* Fixed auto-compact dropping recent messages when it ran twice in quick succession on a very long conversation
* Fixed most cases of subagents on Fable using usage credits before you had agreed to it, in Claude Desktop's Code tab, Cowork and cloud sessions
* Fixed saving a setting replacing objects under `env` in `settings.json` with `"[object Object]"`
* Fixed every message failing on a custom `ANTHROPIC_BASE_URL` that rejects medium effort: model names there that don't mention Claude or a Claude model family default to high again
* Fixed sandboxed `git pull` on Linux sometimes removing newly staged files from the folder when its output was piped to `head`
* Windows: Fixed Bash commands and hooks repeatedly hanging and failing with `fatal error - add_item`; after one such crash, Claude Code keeps an idle `bash.exe` running while it works
* Fixed turns stopping with "Autocompact is thrashing" right after a very long conversation was compacted several times to fit
* Fixed `git commit` in the sandbox deleting hidden files from the commit when `--amend` was the text of its message
* Fixed the terminal freezing after every compaction in sessions with very large transcripts, outside fullscreen mode (anthropics/claude-code#121671)
* Fixed cloud sessions adding "Generated by Claude Code" or the session link to pull request descriptions when the session's `attribution` settings hide them
* Fixed automatic compaction failing turn after turn without a word; the third failure in a row now shows "Could not compact" and the cause
* macOS: Fixed a system memory leak when a session stays open through an npm update. Restart older sessions to stop it, and your Mac to get the memory back (anthropics/claude-code#113733)
* Fixed Claude Code not saying so when the sandbox is on in your settings but can't run, such as when bubblewrap or socat is missing on Linux
* Fixed refused requests when a sign-in profile's `base_url` is a gateway that rejects streamed tool input; set `CLAUDE_CODE_ENABLE_FINE_GRAINED_TOOL_STREAMING=1` if yours accepts it
* Fixed cloud sessions not warning about unpushed commits in repositories that began empty or have submodules, or about uncommitted edits in submodules
* Fixed Claude Code often waiting 5 minutes or more to retry when a 429 or 5xx error's text never arrived; 503s and auto mode through a gateway still wait (anthropics/claude-code#117976)
* Fixed Claude Code renewing your claude.ai login and telling you to run `/login` when a claude.ai connector refused a request
* Fixed `git add -A` in the Linux sandbox staging untracked files, such as `.mcp.json`, that `git stash -u` had skipped earlier in the same command
* Fixed startup freezing for ten minutes on macOS when the system's preferences service stops responding
* Fixed a full NFS home directory on Linux emptying the lists of marketplaces and installed plugins, or cutting off a plugin's files, which turned plugins off
* Fixed background sessions sometimes staying at "starting…" and never running their prompt when the computer was slow to start them
* Fixed `--continue` and `--resume` missing the messages since an auto-compaction when an interactive session exited mid-turn and a recent reply had been interrupted
* Fixed commands such as `(git add -A && git commit) 2>&1 | tail` hanging on macOS when git or a git hook leaves a process running (regression in 2.1.359)
* Fixed `claude setup-token`, `claude agents`, `claude doctor` and other commands hanging when they can't read the keyboard; they now say why and exit
* Fixed tools that start Claude Code in a terminal getting stuck at the folder trust prompt
* Fixed a resumed subagent losing its earlier messages after a crash or a full disk cut off the last line of its transcript
* Fixed `git add .` silently leaving out tracked files such as `package.json` after `git rm -r --cached .` when `CLAUDE_CODE_SUBPROCESS_ENV_SCRUB` is set on Linux; it now names them
* Fixed the Glob tool not finding paths with square brackets, such as the Next.js route `app/[id]/page.tsx`, and matching every file for a pattern that starts with `#`
* Fixed the Grep tool finding nothing when its glob is an absolute path inside the searched folder, such as `/home/me/project/src/*.ts`, and searching inside `.git` and other version control folders when given a broad glob such as `**/*`
* Fixed Claude being told that a running command or agent was rejected when you pressed Esc after answering something else, which could make it do the work twice
* Fixed Claude silently starting without a `CLAUDE.md` that exists but can't be read: it now tells you, except in background sessions, single `-p` runs and Agent SDK programs
* Fixed some commands that name a script waiting up to 20 minutes before they ran
* Fixed "try again" losing the prompt's images and pasted text when an error cut the reply short and a long session then sat idle
* Fixed Claude treating Grep and Glob results as complete when the search had crashed partway
* Fixed most cases of sessions on an Amazon Bedrock application inference profile switching to a model outside the profile's region after a safeguard flags a message. With no fallback in the region, the turn ends
* Fixed Claude forgetting a skill's instructions when a reopened conversation is summarized in a terminal or VS Code, on Bedrock, Vertex, Foundry and other setups without feature flags
* Fixed most large pasted or dragged PNG images losing colors before Claude saw them (some with transparency are still affected)
* Fixed a repository's CLAUDE.md and rules not loading when Claude enters one of its worktrees in a session that started in a parent folder
* Fixed Esc and Ctrl+C not stopping Claude after you had stopped a `!` command or a skill with a prompt queued
* Fixed being signed out when `claude` refused to start because it couldn't read the keyboard
* Fixed Claude ignoring or doubting instructions that you sent directly to a subagent or teammate, such as to wait or to leave something out
* Fixed auto mode blocking routine clean-ups, such as deletes in loops or scripts, under unrelated `Read`, full-path `Edit` or `Bash` rules of your own (Linux and macOS; not yet in Desktop)
* Fixed MCP servers that you add or remove being undone when another session exits at the same moment
* Fixed plan mode chats failing with "Prompt is too long" after compaction when the plan file had large embedded images
* Windows: Fixed replies losing words or covering the prompt in the classic console on Chinese, Japanese and Korean Windows
* Fixed incomplete LSP results while `typescript-language-server` loads a project; lookups now wait. To opt out, set `tsserver.useSyntaxServer` to `auto` in the plugin's `initializationOptions`
* Fixed Desktop's Code tab losing a running MCP task when you edit a later message
* Fixed Bedrock subagents on `haiku`, `sonnet` or `opus` leaving the session's region after Claude ran a skill with a `model` setting
* Fixed Claude Desktop's Code tab blocking the sites that a command needed after you approved it in auto mode, with sandboxing on
* Fixed `/usage` showing another account's numbers when Claude Desktop and the terminal are signed in to different accounts
* Fixed long chats staying cut to 200K after `/login` to an account with usage credits
* Fixed Stop in Claude Desktop sometimes ending background commands, such as a dev server, when pressed during a shell command on Windows
* Fixed auto-compact waiting until near 1M tokens after a switch from a model with a smaller saved `autoCompactWindow` to one on auto (anthropics/claude-code#122177)
* Fixed Claude sometimes abandoning a background subagent after an API error instead of continuing it
* Fixed `claude -p --output-format stream-json` ending on an empty result in auto mode after a background subagent reported (anthropics/claude-code#119756)
* Linux: Fixed most cases of sandboxed commands failing with "bwrap: Can't create file … Permission denied" when several sessions share a folder on NFS
* Fixed a message running twice when it was sent to a conversation whose background session was still starting or restarting
* Fixed queued tool calls still running after you denied an earlier one without a note, over Remote Control to a terminal session
* Fixed many cases of background agents, teammates and workflows failing when you switch between Pro, Max or Team accounts in another terminal: they now wait until you choose which account to use
* Fixed `/loop 5m <prompt>` and other plain-text in-session scheduled prompts not running while agents or background tasks kept sending messages, in Desktop, VS Code, cloud and SDK sessions
* Fixed sandboxed commands on Linux failing with "bridge socket is missing" until a restart after the temp folder was cleaned up
* Fixed sandboxed git over SSH failing with "Could not resolve hostname" on macOS and Linux when Claude turned on ssh's batch mode
* Fixed messages sent by name between Claude Desktop sessions splitting the receiver's conversation after it was continued in a terminal or another app
* Fixed a message from another session being dropped or held again after you approved it
* Fixed Claude Code not asking you about a blocked command or site when you wrote while it was working on a message from another of your sessions
* Fixed commands in background sessions on macOS sometimes failing to resolve hosts
* Fixed finished Bash commands and MCP tool calls being reported as timed out, and answered requests being sent again, after the external editor (Ctrl+G) was open past their time limit
* Fixed Claude's replies arriving minutes late in cloud sessions when subagents make many tool calls that run `PostToolUse` hooks
* Windows: Fixed Claude being told about TypeScript and Pyright errors that the language server had sent before Claude's latest edit of the file, including ones that the edit had fixed
* Fixed requests still using the first login after running `/setup-bedrock` or `/setup-vertex` twice in one session
* Fixed uncommitted new files disappearing from a cloud session's list of changes after `/clear`
* Fixed Claude not knowing that you had stopped a background command from the web, a phone or Claude Desktop
* Fixed `http://` requests and `http://` hooks failing with the sandbox on, behind an `https://` proxy set in `HTTP_PROXY`
* Fixed PyTorch 2.16 crashing, and Python's `ProcessPoolExecutor` and joblib failing with a permission error, in sandboxed commands on macOS
* Fixed MCP servers failing without asking for a new sign-in when their sign-in server refused a token refresh with a standard error code such as access_denied
* Windows: Fixed permission prompts before every PowerShell command in the Microsoft Store's PowerShell run as administrator, and PowerShell commands failing after the Store updated PowerShell
* Fixed Claude not being told about unfinished background agents when the background subagent that started them failed or finished
* Fixed an open background session sometimes dropping back to the agents list, or `claude attach` exiting with an EPIPE error, when the background service restarted
* Fixed HTTP MCP tool calls on protocol 2026-07-28 timing out after 60 seconds without progress; they now wait up to 5 minutes, or a lower `CLAUDE_CODE_MCP_TOOL_IDLE_TIMEOUT`
* Fixed `/goal` and prompt-based `Stop` hooks rewriting the whole conversation to the prompt cache on every check when connecting directly to Bedrock, Vertex or Foundry
* Fixed git worktrees losing the main checkout's local settings, hooks, and skills after being moved, and on Windows disks with no drive letter
* Fixed skill hooks with `once: true` running again after their first success, for example with a `matcher` such as `Bash|Read` or `*`. To keep a hook running, remove `once`
* Fixed a stopped prompt running later when another turn had started meanwhile
* Fixed Claude starting a second copy of a background agent that was still running in another window when you resumed or forked the conversation
* Fixed Claude leaving background agents stopped after you switch between Pro, Max or Team accounts and choose to continue
* Fixed `/goal` stopping early when its check was slow: the check now gets up to 10 minutes, unless you send a message
* Fixed `claude -p` stopping background subagents that were still working, if Claude had cancelled its scheduled wakeup
* Fixed `--continue`, `--resume` and `/resume` in WSL missing a Windows folder's conversations when its name was typed with different capitalization (anthropics/claude-code#62276)
* Fixed auto mode's prompt about a blocked command offering only "Allow once" in the apps when the command has a `*` or the sandbox is on
* Fixed freezes when the network drive that holds the auto memory folder (`autoMemoryDirectory`) goes offline during a session
* WSL: Fixed sandboxed `git checkout` and `switch` being almost three times slower in projects on a Windows drive (regression in 2.1.359)
* Fixed `git commit` of staged files taking up to twice as long in large repositories with the sandbox on macOS (regression in 2.1.359)
* Fixed `claude -p` on macOS and Linux dropping the end of a failed run's piped output, including its error result, when the reading program was a few seconds behind
* Fixed MCP resource reads failing with "not connected" when the server finished connecting or reconnecting while Claude was replying
* Fixed Claude missing what you typed with a Yes if you then stopped that call, except for calls made by agents and skills
* Fixed `/web-setup` and `/remote-env` being unknown commands when they need a Claude subscription
* Fixed cloud sessions trying a scheduled task three times at once while a payment was past due, after which Claude could miss the task
* Fixed Claude giving a placeholder schedule, such as January 1, to new cloud scheduled tasks that should only run on demand
* Fixed a resumed conversation going back to a skill's earlier arguments or instructions at its second compaction, if the skill had been run more than once
* Fixed auto mode blocking a subagent's action that you asked for after interrupting Claude
* Linux: Fixed a 2.1.359 regression that could make Elastic Defend kill sandboxed Bash commands (exit code 137)
* Fixed the terminal freezing when resuming a session that edited files on a network share that doesn't answer (anthropics/claude-code#119552)
* Windows: Fixed Claude Code hanging at start when `.claude/settings.local.json` lists a folder on a drive that isn't responding (anthropics/claude-code#69769)
* Fixed Claude going back to work on a `/goal` that you cleared while it was being checked
* Fixed permission prompts for commands not offering "Always allow" after a message from another of your sessions
* Fixed Claude being unable to resume background agents that Stop or another session had ended in a cloud or `claude remote-control` session
* Fixed a message from another session or a subagent reaching Claude after your later prompt or interrupt, instead of before it, when you connect through an LLM gateway
* Fixed retries giving up in about half the usual time when a cloud provider or custom `ANTHROPIC_BASE_URL` reports an overload inside the response stream
* Fixed plugins loaded with `--plugin-url` being dropped after `/background`, `/fork`, pressing `←` to open agent view, or a restart such as `/tui`
* Fixed a stopped shell command leaving its detached processes running on heavily loaded Linux machines
* Fixed a background session being marked as failed while still running when it was opened from `claude agents` before the background service had restarted
* Fixed `/permissions` not warning when you add a deny rule that never matches, such as `Write(path)`
* Fixed an old top-level `autoCompactWindow` of 400K or less applying to Opus 5.6 and Sonnet 5.6 after you moved the 5.5 models to auto or a larger size; 5.6 now uses auto
* Fixed a self-paced `/loop` in the terminal stopping for good after an API error if its run had waited behind another prompt, `/compact` or a background task
* Fixed `/update-config` and the keybindings skill pointing Claude at `~/.claude` instead of `CLAUDE_CONFIG_DIR`; changes already saved in `~/.claude` aren't moved
* Fixed a resumed workflow stopping at the limit of 1,000 agents because agents that had already finished were counted again
* Fixed background sessions going back to their launch model after a restart when the model had been changed over Remote Control
* Fixed an agent's `effort` being ignored when it runs as the main session with `--agent` or the `agent` setting and no effort level is set
* Fixed Cmd+C copying nothing from text selected in fullscreen Claude Code in Claude Desktop's Terminal pane on macOS
* Fixed WebSockets failing in the sandbox on allowed sites whose HTTPS it inspects
* Fixed `/sandbox` listing file rules that don't hold when `sandbox.filesystem.disabled` leaves files open
* Fixed cloud sessions with several repositories ignoring `attribution: false` in a repository's `.claude/settings.json`
* Fixed program status (OSC 7501), and Shift+Enter over SSH, staying off for the whole session after a slow start (anthropics/claude-code#110826)
* Fixed a subfolder's `AGENTS.md` not loading when Claude reads a `~/` path and the home directory is `/`, and being sent to Claude twice when read by a path such as `./lib/AGENTS.md`
* Fixed some sandboxed Bash commands being refused on a full disk, after changing into a subfolder or in folders outside any git repository
* Self-hosted runner: Fixed a runner started for one session polling forever when that session ended before the runner's first poll; it now deregisters and exits
* Fixed Claude blaming the app when your own `PermissionRequest` hook denies a call: it's now told that a hook did (anthropics/claude-code#122816)
* Fixed Claude not being told that a skill you had typed was stopped before it finished
* Fixed Claude sometimes taking another step before reading an interrupting message after a cloud session restarted
* Windows: Fixed a cause of Grep and Glob failing when the computer is low on memory
* Fixed `--permission-prompt-tool` failing with "invalid result" when its answer exceeded the MCP output limit, such as an approval that echoes a large file (anthropics/claude-code#109249)
* Fixed some MCP servers needing a new sign-in after a plugged-in Mac went back to sleep during a token refresh
* Fixed Claude failing with "Cannot enter worktree" after you approved a switch from one git worktree to another outside `.claude/worktrees/` (not in Claude Desktop)
* Fixed a resumed session saying nothing about one-time reminders that came due, or repeating scheduled tasks that expired, while it was closed
* Fixed runs of a recurring scheduled task piling up while a panel was open
* Fixed a cloud session finishing its work before reading a message that another of your sessions sent while a permission prompt waited
* Fixed most background subagents started by another subagent, or running under a skill's denied tools, not waking in the terminal when the Monitor watch they waited on ended
* Fixed subagents on auto compacting near 1M tokens when the main model used a top-level `autoCompactWindow`
* Fixed auto mode in the terminal and VS Code asking for permission when Claude saves memory and `projects` in `CLAUDE_CONFIG_DIR` is a symlink to `~/.claude/projects`
* Fixed Claude being told that a background command may have crashed the computer after you quit Claude Desktop or VS Code normally
* Fixed Remote Control not showing a message from another Claude session on claude.ai when it arrived while Claude was working
* Fixed Claude's final message sometimes staying hidden on phones and the web until Stop hooks finished, when a Remote Control session is in focus view
* Fixed vim mode's `.` deleting text from the next line when it repeats a one-line Visual delete or change near the end of a line
* Linux: Fixed Grep and `@` suggestions losing their results when a file or folder on a slow network drive can't be read
* Fixed Claude stopping to ask for `/add-dir` when publishing an artifact that it had saved outside the working directory
* Fixed Claude sending skill files from Cowork cloud sessions that could not be saved because of their size, deep paths or duplicate paths
* Fixed the up arrow in a subagent's view recalling text you never sent it, such as its task, a compaction summary or, in a fork, the main conversation's prompts
* Fixed follow-up messages to a subagent with `isolation: "worktree"` sometimes being refused when git was briefly slow
* Fixed memory saves asking for approval, and background memory saving nothing, when the `projects` folder in `CLAUDE_CONFIG_DIR` is a symlink to `~/.claude/projects` (anthropics/claude-code#98044)
* macOS: Fixed `log show` and other `log` commands failing in zsh, which could make Claude report the system log as empty
* Fixed a Git credential helper window opening by itself on Windows with portable Git, during the background check for removed skills and plugins
* Fixed the changed-files card in Code sessions listing files that another session's `git pull` changed (anthropics/claude-code#119730)
* Fixed the claude-api skill moving Amazon Bedrock projects from an EU model ID to a global one when migrating to Claude Fable 5.2
* Fixed the view sometimes jumping to the end of a long reply when it finished while you were scrolled up reading it in fullscreen mode
* Fixed `claude agents` showing a session as still working after its reply was cut off at the output token limit
* Fixed Claude replying twice when a Monitor exits or expires right after its last output
* Fixed skills, commands and agents not updating during a session when `permissions.additionalDirectories` changes in `.claude/settings.local.json`
* Fixed `claude --bg --resume` replacing a session's name with a generated one
* Fixed Option+hyphen stopping Claude, or closing a question while you type, in macOS Terminal with "Use Option as Meta key" on (anthropics/claude-code#81240, anthropics/claude-code#96755)
* Fixed text pasting twice when the terminal pastes and also passes the key on to `chat:imagePaste`, as Ghostty can be set to do (anthropics/claude-code#96387)
* Fixed `claude plugin details` and `/plugin` leaving out a plugin's agents in subfolders, and commands in subfolders or named in `plugin.json`
* Fixed the "Network request outside of sandbox" dialog giving no warning when "don't ask again" couldn't be saved to your settings file
* Fixed a search that zsh refused to run, such as `grep foo *.xyz` with no such file, being reported as "No matches found"
* Windows: Fixed a session run as administrator not hearing back from a normal session that it messaged
* Fixed a teammate that fails to start leaving an idle tmux pane open when tmux, or a program standing in for it, drops a request
* Fixed keys bound to `app:exit` in `keybindings.json` doing nothing at the prompt; they now work like Ctrl+D
* Fixed resizing the terminal in fullscreen sending image thumbnails again that aren't on screen, which was slow over remote connections (anthropics/claude-code#122434)
* Fixed the task list reopening whenever Claude created or updated a task after you had hidden it with Ctrl+T (anthropics/claude-code#116365)
* Fixed transcript search highlighting the wrong text in fullscreen after new output, a jump between prompts or a change in window height
* Fixed `/skills`, `/plugin` and `claude plugin details` overstating the token cost of skills and commands marked `disable-model-invocation`
* Fixed the built-in chart tool silently drawing the last of two same-named XML columns; it now refuses to, or says so (anthropics/claude-code#122566)
* Fixed dragged macOS screenshot thumbnails not attaching in background sessions
* Linux: Fixed commands that name a script starting slowly in large folders on NFS drives
* Fixed artifacts refusing working-folder files in local Claude Code sessions after you approved the publish, when an ask rule in `permissions.ask` covers all of `Read`
* Fixed wrong advice in the `/claude-api` skill on archiving Managed Agents environments, stopping self-hosted workers, pasting credentials and caching web search requests
* Fixed files saved by `/copy` staying in the temp folder past `cleanupPeriodDays`
* Fixed `claude --resume <id>` showing a blank terminal while it waits for a session's folder on a network drive that has stopped responding
* Fixed the "hook failed" notice never showing for a hook that can't start when it first failed in a subagent, on a rejected or interrupted tool call, or on a blocked prompt
* Fixed `/update-config` suggesting project settings files for bypass permissions mode, and for any default mode in VS Code, where they have no effect
* Fixed the left arrow moving the session to the background when `left` is set to `null` in `keybindings.json`
* Fixed edit approval prompts showing `<U+0020>` at the end of lines that Claude didn't change
* Fixed `claude doctor` calling a working `claude` shell alias invalid when it's written with `$HOME`
* Fixed the Claude Opus 4.5 retirement date shown on Microsoft Foundry, which is February 22, 2027
* Fixed the conversation keeping its old width or colors after the terminal was resized or changed theme while the `ctrl+o` transcript was open
* Fixed telemetry set to print to the console being drawn over a background session opened from `claude agents` (anthropics/claude-code#84544)
* Fixed the line that `/fork` prints in the terminal still saying "session running" after the fork has finished (anthropics/claude-code#116041)
* Fixed `claude plugin details` listing a plugin's command twice when a skill has the same name
* Fixed Ruby syntax highlighting stopping at the first non-English letter of a name, such as in `:zażółć`
* Fixed the picture that Ctrl+S copies from the Models view of `/stats` showing dotted boxes in place of the chart's corners (anthropics/claude-code#107015)
* Fixed the "Tokens per day" chart in `/stats` repeating a date when it has only two or three days
* \[VSCode] Fixed some cases where your changes were lost after you closed an "edited text only" diff tab and chose Save
* \[VSCode] Fixed a rare case where saving a terminal diff to accept it applied the edit to other lines than it showed
* \[VSCode] Fixed chats on Amazon Bedrock, Google Vertex AI and Microsoft Foundry inheriting, through `ANTHROPIC_DEFAULT_*_MODEL`, the model version picked in the Claude Code session that opened VS Code
* \[VSCode] Fixed a new session's unsent text being lost when a folder is added to an empty window
* \[VSCode] Fixed a claude.ai sign-in that couldn't be saved, such as on a full disk or with an unwritable `~/.claude`, silently leaving you on your previous account
* \[VSCode] Fixed Remote Control starting in a session that belongs to another sign-in
* \[VSCode] Fixed a skill's answer carrying over when you sign in to a different account in the same chat
* \[VSCode] Fixed the session list not showing when a side bar session in the background is working, needs input or has finished (anthropics/claude-code#93898)
* \[VSCode] Fixed attachments without text disappearing from the message box without a word when the window reloads
* \[VSCode] Fixed the chat showing nothing when a background hook fails
* \[VSCode] Fixed some messages from other sessions not showing in the chat, such as plain text and messages delivered together
* \[VSCode] Fixed turns made in a terminal going missing in the panel when Claude in Chrome's "Enabled by default" setting is on
* \[VSCode] Fixed a rare case where an open session picked up the wrong Console API key after you signed out and in again
* \[VSCode] Fixed a deletion in a command with right-to-left text sometimes being ignored when you approve the command in the new look
* \[VSCode] Fixed "Open here anyway" always failing for a session that runs in the background; the notice now says how to go on, and Try again opens the session once it has ended
* \[VSCode] Fixed a background subagent's commands showing as the main agent's, some as "Stopped", after a compaction and a window reload
* \[VSCode] Fixed a rare case where a file with very long lines had unsaved changes again after you saved it
* \[VSCode] Fixed links to a line or heading of a file ignoring your editor associations, and opening as plain text when an installed extension is that file's default editor (anthropics/claude-code#119845)
* \[VSCode] Fixed the retry note vanishing after 30 seconds while a reply that went silent was still being tried again
* \[VSCode] Fixed the steps of a skill with `context: fork` being impossible to find after the window reloads
* \[VSCode] Fixed long session names being cut in the tab's tooltip and in Go to File, and Go to File not finding a session by a word from the end of its name (anthropics/claude-code#120893, anthropics/claude-code#120985)
* \[VSCode] Fixed the +, mode and command menus staying open after the keyboard moved to the message box
* \[VSCode] Fixed "Reveal in Explorer View" on a file link showing the wrong item when the chat is in its own window
* \[VSCode] Fixed a question's long header being hidden in the new look
* \[Claude Code on the web] Fixed the Auto-fix pull requests setting being ignored when you tap Create PR in a cloud session in the Claude mobile app
* \[Remote Control] Fixed Add a computer giving setup steps that can't work when Remote Control is off for your organization; it now says to ask an admin to turn it on
* \[Claude Tag] Fixed Claude sometimes missing the later replies in a Slack thread when it looked up a single reply from that thread

**2.1.359**

January 5, 2027

**Added**

* Added uploading a skill to your claude.ai account from `/skills`: press Ctrl+Y on one of your own or the project's skills to use it in claude.ai and in Claude Code on your other computers
* Added a warning in `claude agents` when removing a session would delete git-ignored files that exist only in its worktree
* Added your organization's instructions and MCP servers from the admin console to Claude Code in a terminal, for organizations with their own model provider that a terminal can use
* Added a warning when Claude Code can't see your Enterprise Admin Console sign-in, such as with a locked Keychain, and uses your own login or API key
* Added the connectors that your organization set up in Claude Desktop to Claude Code on Amazon Bedrock, Google Cloud, Microsoft Foundry and LLM gateways, when both use the same provider account
* Added bundled skills such as `/code-review`, `/loop` and `/batch` to the Built-in tab of `/plugin`, where you can turn off the ones you don't want
* Added a notice when a skill that you saved to your Claude account from `/skills` has changes on your computer, and one-key updates for it with Ctrl+Y
* Added `/desktop` and `claude --desktop` on Amazon Bedrock, Google Cloud, Microsoft Foundry and LLM gateways, where Claude Desktop on the same computer uses the same provider account
* Added a warning when safeguards flag a compaction and another model writes the summary
* Added Windows and Linux support to `claude mcp add-from-claude-desktop`
* Added a warning, with the command to resume, when a conversation can't be moved back after leaving a worktree
* Added a startup warning for `WebSearch(some words)` deny and ask rules, which permission checks don't match; use `WebSearch` to cover every search
* Added a prompt to allow macOS certificate checks in the sandbox when pip, Terraform or another tool that needs them fails
* Added previews of pasted images in Ghostty and kitty, and a link's address on hover in fullscreen terminals, on Bedrock, Vertex AI, Foundry and gateways
* Added charts in the terminal and VS Code on Bedrock and Vertex AI
* Added a background check, in interactive sessions with auto-update on, that asks whether to keep or delete a skill, plugin or marketplace whose source is no longer available. It contacts each source's host, and can use your git login for private repositories (turn it off with `CLAUDE_CODE_DISABLE_NONESSENTIAL_TRAFFIC`)
* Added a warning in Claude Desktop and VS Code when a `PreToolUse` hook ends with an error and so doesn't block the tool call
* Added the cost of each `/effort` level on Bedrock, Vertex AI, Foundry and gateways
* Added a count of API keys and private keys to usage metrics, to learn how keys could be hidden from Claude without breaking your work: how many of each kind are in prompts and in what Claude reads, never the keys themselves (opt out with `DISABLE_TELEMETRY=1`)
* Added `allowedMcpConfigFlagServers` managed setting, which lets an app such as Xcode start Claude Code with an admin-listed MCP server when `disableSideloadFlags` is set
* Added Shift+Up/Down for effort behind a gateway too, with Opus 5.5, Sonnet 5.5, Haiku 5.5, Fable 5.1 and later versions of each
* Added `s` to the `/fast` dialog to turn fast mode on or off for this session only
* Added a warning when a resumed session on Bedrock, Vertex or Foundry runs a different model than it last used
* Added a warning at startup and in `/status` when CLAUDE.md or a rule is saved as UTF-16, and in `/status` for skills and agents (anthropics/claude-code#120346)
* Added the `bindResolvedPaths` option for command and HTTP PreToolUse hooks: the hook receives `resolved_paths`, the paths that symbolic links lead through, and the file tool call opens only those
* Added `session_root_dir` to hook input: the folder the session works from, such as its worktree, which a shell `cd` does not move
* Added `model_fallbacks` to `claude -p --output-format json`: both models and the reason when the main conversation switches models after an error or a flagged message
* Added `_meta["anthropic/chart"]` on MCP text blocks, so a server can send data for Claude to chart without adding it to the tool's output
* Added Tab completion of program names in shell mode on Windows with Git Bash
* Added a `/status` warning for rule files that load for every file, or may not load, because their frontmatter has an unclosed quote or another broken line, or their `paths` have an unclosed bracket or brace
* Added a warning to `/status` and `claude doctor` when managed `sandbox` settings don't count because another managed source comes first
* Added a note to Claude when a git command in the Linux sandbox commits hidden files as deleted, or records a masked file's fake value
* Added charts in WSL terminals
* Added `promptSuggestion:accept` to `keybindings.json` (context `PromptSuggestion`), to change the key that accepts a suggested prompt (anthropics/claude-code#119188)
* Added `hook_durations` to the `hook_execution_complete` OpenTelemetry event, so you can see how long each hook took
* Added the list of requests that the sandbox blocked to the transcript view on Linux
* Added a `/status` warning for hooks whose matcher names only the removed `MultiEdit` tool
* Added a warning when sandboxed commands can't write to a folder you allowed because it's reached through a symlink
* Added a warning, outside the terminal, that a background MCP task may still be running when you edit or rewind the message that started it and its server doesn't confirm the stop
* Added a warning when `claude mcp remove` can't delete a server's saved sign-in, such as when the macOS keychain is locked
* Added a warning when `CLAUDE_CODE_TMPDIR` or the system temp folder isn't a full path, such as an unexpanded `~/tmp`
* Added a note to `claude plugin validate` for hooks that run `npx` without an exact version
* Added support for Chinese, Japanese and Arabic commas in `disallowedTools` lists, such as `Write，Edit`
* Windows: Added a `claude doctor` warning that explains a stray file named `nul` left by a hook or status line
* Self-hosted runner: Added a log warning that names a session's files that the runner meant to delete but that may still be on disk
* Added a warning on stderr when `claude -p` can't reach an HTTP hook on localhost that skips your proxy
* Added a Claude apps gateway startup warning when `AWS_USE_FIPS_ENDPOINT=true` is set and an Amazon Bedrock upstream has no `base_url`
* Self-hosted runner: Added `--ready-idle-counts-as-idle`, which keeps a session re-opened with nothing to run until `--release-idle-session-min` instead of releasing it at `--startup-timeout-min`
* Added support for mods calling `on()` from any hook, so a mod can add a hook only once it is needed
* Added Windows support to `$.audio.speak` in mods
* \[VSCode] Added Ctrl+Esc to focus Claude on macOS, since recent versions take Cmd+Esc for Game Overlay
* \[VSCode] Added a "teleport again" link that gets the latest messages of a cloud session you opened but haven't continued locally
* \[VSCode] Added search by branch and an "Open on claude.ai" button to the Cloud list
* \[VSCode] Added the spend limit of a Claude apps gateway to Account & usage
* \[VSCode] Added an "Open folder" button for a Remote Control session that ran in another folder on the same computer
* \[VSCode] Added Quote and Side question for text selected in the Bookmarks panel
* \[VSCode] Added the Learn Claude Code checklist on Bedrock, Vertex, Foundry and gateways
* \[Claude Code on the web] Added a warning before you archive or delete a cloud session with files that aren't on GitHub, for some sessions started without a repository on individual plans
* \[Claude Code on the web] Added a notice in some cloud sessions when their unpushed work or files could soon be lost; it also says how to keep them
* \[Claude Code on the web] Added a "See how to fix" button when GitHub refuses a new cloud session access to its repository; it opens a check of your GitHub access in settings
* \[Claude Tag] Added a "Who can tag Claude" choice to the launch step of Claude Tag setup for Slack, so Owners can limit who can use Claude before it goes live
* \[Claude Tag] Added answer buttons to some of Claude's questions in Slack: pick an answer, or choose Other and Claude asks what you'd like instead
* \[Code Review] Added a chart of billed cost per day, split by what started each review, to the cost card on the Code Review analytics page

**Changed**

* Changed `sandbox.enabled` in your user settings to apply in every project. To turn the sandbox off for one project, run `/sandbox` there
* Changed (breaking) settings files with a mistake, comment or trailing comma: their deny, ask and `sandbox` rules can now apply, and block commands. Run `claude doctor`, and fix the files it lists
* Changed Bash commands to skip the file diff on SMB (`cifs`) mounts on Linux and WSL, where it could make `mv` or `git gc` fail and lose files; set `bashEditDiffEnabled` to true to keep it
* Changed the default effort from high to medium, as for current models, for Mythos Preview and model names Claude Code doesn't recognize, such as gateway aliases and Foundry deployment names. To keep high, run `/effort high`
* Changed agent teams, from March 2, 2027: new split-pane teammates refuse messages from a lead still on 2.1.323 to 2.1.347. Restart it, or run `/config teammateMode=in-process` in it
* Changed requests to Anthropic's API to leave out tool run times and other analytics-only details when `DISABLE_TELEMETRY`, `DO_NOT_TRACK` or `CLAUDE_CODE_DISABLE_NONESSENTIAL_TRAFFIC` is set
* Changed (breaking) self-hosted, `claude -p` and Agent SDK sessions: some mistakes in a settings file that turns on the sandbox now stop them starting. Fix the file, then restart any runners
* Changed auto mode to decide more deletes it used to refuse, such as `ssh host "cd dir; rm -rf $DIR/*"`. To keep refusing these on self-hosted runners, add a deny rule for any one Bash command, such as `Bash(shutdown:*)`, to the managed settings in effect there: server-managed settings if your sessions receive them, otherwise the runner's `managed-settings.json`
* Changed (breaking) `allowManagedPermissionRulesOnly` to cover the sandbox, HTTP hooks included. Allow sites in `sandbox.network.allowedDomains`, and folders in `sandbox.filesystem.allowWrite`
* Changed `/heapdump` to leave message text out of the heap snapshot; it keeps sizes and the names of classes, functions and properties, which can come from your data. `/heapdump --with-text` keeps the text
* Windows: Changed PowerShell's delete check to also block `Remove-Item` on `$HOME`, `$env:USERPROFILE` and the variables for system folders (anthropics/claude-code#111755)
* Changed most sessions on a Free, Pro or Max plan to no longer export OpenTelemetry data to a collector that only server-managed settings name
* Changed OpenTelemetry API errors to leave out text that they quote from the conversation, unless your settings record prompts, replies and tool content
* Changed `claude --bg` to exit with an error on arguments that it could misread, such as `-c-verbose`, a `--resume` value that starts with a dash, or piped text that is one dash-led word; type options apart (`-c --verbose`)
* Changed `--permission-prompt-tool` to refuse an allow whose `updated_input` differs from the tool's input; send a changed input as `updatedInput`
* Changed Claude Code on Bedrock, Vertex, Foundry and gateways to also load the plugins and skills that Claude Desktop offers on the same computer, once Claude Desktop has 2.1.359 too. They stay after Claude Desktop is uninstalled. To turn this off, set `syncClaudeAiPlugins` and `syncClaudeAiSkills` to `false`
* Self-hosted runner: Changed (breaking, since 2.1.283) `checkout` and `post-session` hooks under Anthropic-managed git: `GIT_SSL_NO_VERIFY` isn't passed on. For its address, set `GIT_SSL_CAINFO`
* Changed Claude Code to no longer open files such as `.npmrc` and `.envrc` for usage data, which it did to see whether your repository uses a private package registry or a secrets manager
* Changed Claude Code in GitHub Actions to load feature flags without naming the repository or who started the run, since no flag uses the names
* Changed `claude --teleport --bg <session>`, `claude -w --bg <name>` and `claude --resume --bg <id>` to exit with an error in some cases when no prompt is typed; put the value before `--bg` (`-w <name> --bg`)
* Changed effort to be on by default on Bedrock, Vertex AI and the Claude apps gateway, including for model names Claude Code doesn't recognize, such as newer models and inference profile ARNs. If requests then fail behind a proxy, set `CLAUDE_CODE_MODEL_CAPABILITIES=-effort`
* Changed auto mode in SDK apps and the GitHub Action: Bash commands with syntax such as `$` or `~` are now checked, and can be refused, even if an allow rule matches; an exact rule for the whole command still skips the check
* Changed `--continue`, `--resume` and `/resume` to ask before continuing a session from another provider. With `-p`, Claude Code stops instead
* Linux: Changed `CLAUDE_CODE_SUBPROCESS_ENV_SCRUB` to apply `sandbox.enabled` file limits, even to `excludedCommands`. Allow paths with `sandbox.filesystem.allowRead`/`allowWrite` in user settings
* Changed `CLAUDE_CODE_SUBPROCESS_ENV_SCRUB=1` to ignore sandbox settings such as `allowUnixSockets` and `httpProxyPort` in project and local settings; move them to user settings, `--settings` or managed settings
* Changed sessions to stop with an error until server-managed settings load, when those settings set `ANTHROPIC_BASE_URL`, a cloud provider or an API key
* Changed auto mode `soft_deny` and `hard_deny` lists in user settings to add to the built-in rules; use `--settings` or managed settings to replace them
* Changed a message sent before Claude starts thinking or replying to restart the turn, so both messages get one answer
* Changed local MCP servers to not start, or to skip a search-path entry, in some cases where their settings hold an unexpanded variable, such as `%NAME%`; the message says to write the full path instead
* Changed `WebFetch(domain:…)` rules in `permissions.deny` and `permissions.ask` to read `.example.com` as the site and its subdomains, and `example.com:*` as every port
* Changed `claude -p` with telemetry or feature flags off to stop before it continues another account's session, unless you pass `--allow-account-switch`
* Changed Bash in SDK apps and the GitHub Action: outside auto mode, commands with rare syntax like `{{json .State}}` now go to `canUseTool` or are denied, even if an allow rule matches
* Changed a settings file that gets a mistake during a session to keep its last good version in force, with its hooks but not its allow rules, until it is fixed
* Changed cloud sessions, voice mode and claude.ai connectors to be off under an Enterprise Admin Console sign-in even when you set `ANTHROPIC_BASE_URL` yourself
* Changed the built-in `general-purpose` agent to use Claude Code's main system prompt instead of a separate, shorter one
* Changed Remote Control, which shows your session on your other devices, to upload an edit's diff without a whole copy of the file, and `claude remote-control` to attach no whole-file git diff for git-ignored files
* Changed "always allow" for a site that the sandbox blocked to be saved in your user settings, so it holds in all your projects
* Changed plugins listed with their marketplace's own git address: if the marketplace's `ref` is a commit id, they now stay at that commit unless they name a `ref` or `sha`
* Changed a subfolder's own `.claude/settings.local.json` to grant no outside folders while `blockReadsOutsideWorkingDirectories` or `blockWritesOutsideWorkingDirectories` is on; use `/add-dir`
* Changed Claude Code with telemetry or feature flags off to ask before a session in the terminal continues on another account. `CLAUDE_CODE_DISABLE_ACCOUNT_DIALOG=1` turns this off
* Changed tool and network permission prompts, outside screen reader mode: typing words other than "yes", such as "stop", and pressing Enter now says No and puts them in the message box
* Changed the typing cursor to your terminal's own on Bedrock, Vertex, Foundry and signed-in gateways, and with telemetry off; set `CLAUDE_CODE_NATIVE_CURSOR=0` to go back
* Changed sessions at an Enterprise admin console gateway to send tool search requests. If the gateway refuses them with an error other than 400 or 422, turn off "Enable tool search" in the console
* Changed Backspace and Delete inside the placeholder of a long paste to remove the whole placeholder instead of one character
* Changed `disableBundledSkills` and `CLAUDE_CODE_DISABLE_BUNDLED_SKILLS` to also turn off skills that come in built-in plugins, such as `/plugin-authoring`
* Changed the default WebSearch limit from 200 to 1,000 calls (`CLAUDE_CODE_MAX_WEB_SEARCHES_PER_SESSION` sets another)
* Changed the first request to wait up to 30 seconds for server-managed settings that set `ANTHROPIC_BASE_URL`, `ANTHROPIC_API_KEY`, `ANTHROPIC_AUTH_TOKEN` or a cloud provider
* Changed `ExitWorktree` to keep a worktree that a subagent or an agent team teammate is still using, even with `discard_changes`
* Changed the folder trust prompt to open with neither option selected, so an extra Enter no longer exits
* Changed Claude Code to ask once whether to switch models when a message is flagged on third-party providers and with telemetry off; set `switchModelsOnFlag` to skip the question
* Changed messages sent during a long shell command to move it to the background, so Claude reads them sooner, on Bedrock, Vertex and Foundry and with telemetry off
* Changed Claude in Chrome to follow your organization's Claude in Chrome policy when `ANTHROPIC_BASE_URL` is set
* Changed `/insights` to a built-in plugin, which you can turn off in `/plugin`, to write its findings and advice in the language you set in `/config`, and to show where each suggested CLAUDE.md addition should go (anthropics/claude-code#103428)
* Changed `/claude-api harness-audit` to tell Claude not to run, import or build the project's code during an audit
* Changed Claude Desktop Code sessions on a Console sign-in to wait up to 30 seconds for a renewed sign-in at startup, and to stop with a sign-in message if none arrives
* Changed prompt and agent hooks on Amazon Bedrock to stay in the regions of a managed `availableModels` list when `availableModelsMatch` is `"exact"`
* Changed `autoMemoryDirectory` in a subfolder's own `.claude/settings.local.json` to be ignored; set it in the repository root's file
* Changed `/autofix-pr` to start its cloud session in auto mode, unless auto mode is turned off
* Changed `updatedPermissions` from hooks, SDK hosts and `--permission-prompt-tool` to skip allow rules that have no `ruleContent` and carry unrecognized fields
* Changed `--restricted` sessions to message only their own subagents and teammates, except from cloud sessions; name SendMessage in `--tools` to allow more
* Changed auto mode to tell Claude when you say No on the prompt about a blocked command
* Changed `PostToolUse` hooks on Bedrock, Vertex and Foundry and with telemetry off: if your message moves a command to the background, they run before it ends, with no output. `CLAUDE_CODE_DISABLE_BACKGROUND_TASKS=1` keeps commands in place
* Changed an Enterprise Admin Console sign-in to apply from startup on macOS even when user settings set `CLAUDE_CONFIG_DIR`
* Changed new background sessions started by a Claude Desktop session under a corporate launcher to use the app's or launcher's gateway (`ANTHROPIC_BASE_URL`), and to stop if they restart without one
* Changed what Claude is told after a Deny with no note in a cloud or Remote Control session: it is asked not to retry that action and to continue with the rest of the task
* Changed pictures and documents that Claude saves from connectors and the web in Claude Desktop on third-party providers: private on macOS and Linux, marked as downloaded on macOS and Windows
* Changed sandboxed commands on macOS and Linux to write npm's logs to the sandbox's temp folder; `~/.npm/_logs` is no longer writable by default
* Changed `CLAUDE_STREAM_IDLE_TIMEOUT_MS=300000` on Amazon Bedrock: to cut a reply at 5 minutes while it's still getting keep-alive pings, also set `CLAUDE_ENABLE_BYTE_WATCHDOG=0`
* Changed `-p` sessions to leave old subagent worktrees in an untrusted repository they `cd` into, or open without `project` or `local` in `--setting-sources`. If it's yours, trust it to restore cleanup
* Changed subagents that use the organization's MCP server in place of their own: a `tools` list that names some of that server's tools now limits them to those
* Changed idle compaction to also run when your last turn ended with Esc or a server error
* Changed links in Claude's replies to file paths, `#anchors` and uncommon schemes such as `tel:` to show their address beside the link text
* Changed the footer's mode arrows from ⏵⏵ to ►► on Windows and Linux; tools that read the screen should accept both
* Changed exiting a worktree session to hold tool calls of Claude, its subagents and teammates while a `WorktreeRemove` hook runs
* Changed `--include-partial-messages` on Amazon Bedrock to include `ping` keep-alive events, which are safe to ignore
* Changed git reads in self-hosted runner sessions without workspace trust, such as with `--trust-workspace false`, to need git 2.29 or later to download a partial clone's missing objects
* Changed WebFetch to check permission for platform.claude.com pages other than documentation, the cookbook and install scripts
* Changed subagents to get the task-tracking tools based on their own model, not the session's
* Changed the subagent list under the prompt to show a waiting subagent's task before what it is waiting on, and a subagent's progress after its task instead of replacing it
* Changed `/claude-api` to turn on and off with the built-in Claude Platform plugin in `/plugin`
* Changed `/claude-api harness-audit` to check tests, callers and providers first, and to skip patches for behavior a test calls intended, except removals, security flaws and what the model rejects
* Changed the `/claude-api` skill to start Managed Agents sessions with a plain message unless you ask for an outcome or already use one, and to give open-ended jobs a spend or time limit
* Changed fullscreen mode over SSH in Ghostty to pause the mouse while the window has no focus, so a dropped connection doesn't fill your shell with mouse codes (not in tmux)
* Changed most animations to hold still on Windows and WSL when Windows' "Animation effects" is off. To bring them back, turn off "Reduce motion" in `/config`
* Changed detailed beta tracing to leave `new_context` and `system_reminders` off spans for hook, title, compaction and similar side requests when `OTEL_LOG_ASSISTANT_RESPONSES=0`
* Changed `guardrail.input_tagging: last_message` on the Claude apps gateway to also tag the words typed beside an attached file
* Removed `CLAUDE_CODE_ALWAYS_ENABLE_EFFORT`, as effort is now on by default. For Opus 4.5 on Bedrock, Vertex AI or the gateway, set `CLAUDE_CODE_MODEL_CAPABILITIES=claude-opus-4-5=effort`
* Removed ML-DSA-44 from TLS handshakes with most non-Anthropic servers, changing the JA4 fingerprint there. JA4 firewall rules: add the new fingerprint, and keep the old one
* Removed support for the retired Documents plugin. Claude Code no longer runs its `doc_*` tools, so you can uninstall it
* Deprecated `sandbox.enableWeakerNetworkIsolation` in favor of `com.apple.trustd.agent` in `sandbox.network.allowMachLookup`. `true` and a managed `false` still work
* \[VSCode] Changed the panel with telemetry or feature flags off to refuse to continue another account's session. `/fork` continues it in a copy
* \[VSCode] Changed Claude's commands on macOS to use the project's virtual environment, if it was active when you opened the editor
* \[VSCode] Changed switching to a cloud session's branch to leave out a commit on origin that the session didn't report, and say so
* \[VSCode] Changed the title of system notifications (`claudeCode.systemNotifications`) to "Claude Code" in organizations with a HIPAA configuration or zero data retention
* \[VSCode] Changed the side bar's oldest session to ask for its own sign-in, like the others, after you sign out and sign in to another organization with a Console API key
* \[VSCode] Changed turning on Remote Control for all sessions to skip archived chats that are still running
* \[VSCode] Changed a reopened archived chat to follow the Manual or Plan mode last picked for it in another tab or window
* \[Claude Code on the web] Changed Stop in your own cloud sessions to end only Claude's current reply; background agents keep running, and you can stop them separately
* \[Claude Code on the web] Deprecated the original Diffie-Hellman, even with servers that support newer methods: it can end any day; if a program can't connect then, have Claude drop DHE for that server

**85 improvements**

* Improved Write so that Claude checks for an existing file before it creates one, instead of replacing it without a word (anthropics/claude-code#96852)
* Windows: Improved fullscreen in Windows Terminal, the classic console and WSL: replies now appear as Claude writes them
* Improved recovery from short network outages: without hooks set up, Claude Code now retries within seconds of the network returning, instead of up to 40 seconds later
* Improved how fast sandboxed commands start on Linux and macOS, most of all on Macs with security software that checks each program's start or with long lists of denied paths
* Improved how fast Bash commands start, by testing the `rm` protection for the home folder once per session instead of before every command
* Improved auto-compact on Bedrock, Vertex and Foundry, and with telemetry off: Sonnet 5, Sonnet 4.6 and Haiku 5.5 fail to write the summary less often
* Improved ctrl+x on a section in `claude agents` to say which sessions would lose uncommitted changes or git-ignored files before you press it again to remove them
* Improved sandboxing: after a command has to run outside the sandbox, Claude goes back to running the next ones inside it
* Improved startup of slow local MCP servers: they now have 60 seconds to connect instead of 30, unless you set `MCP_TIMEOUT` or pass `--mcp-config` in `-p` and SDK runs
* Improved resuming after a crash: Claude now checks whether a background command caused it before running that command again
* Windows: Improved Bash command speed on machines where Git Bash sometimes takes over 10 seconds to start
* Windows: Improved PowerShell guidance so Claude is less likely to turn non-English text into `?` when it replaces text in UTF-8 files with a BOM; files already changed aren't repaired
* Improved wide tables and long code lines in fullscreen terminals on Bedrock, Vertex AI, Foundry and gateways: they keep their shape and scroll sideways
* Improved fallback after a flagged response: the fallback model is now told which tool calls had already started, so it is less likely to repeat them
* Improved the Auto-memory switch in `/memory`: it says which projects it covers, and turning it off now works in a project with its own setting
* Improved WebFetch to include a page's authors and dates, and a YouTube video's channel, date, length and description
* Improved long waits on Bedrock, Vertex AI, Foundry and gateways: Claude goes on soon after its background job ends
* Improved the agent panel: a background agent that waits for a usage limit, or that has been retrying for a minute, now says so and when it tries again (anthropics/claude-code#96231)
* Improved how fast sandboxed commands finish in repositories with a large `.git` folder, such as ones with many Git LFS files
* Improved responsiveness in auto mode when many subagents work in one git repository
* Improved long skill lists on Bedrock, Vertex and Foundry: descriptions are shortened to fit instead of dropped
* Improved `/resume` search to find a conversation by its title's words in any order
* Improved `/update-config` in the desktop app and VS Code to use about 14,000 tokens of context instead of 120,000
* Improved the speed of file edits in Remote Control sessions, most of all on Windows
* Improved image handling on the Anthropic API when feature flags don't load, such as with telemetry off: long conversations keep more images, and large screenshots are sent at higher resolution
* Improved OpenTelemetry cost and token metrics on Bedrock, Vertex AI, Foundry and gateways that you sign in to: they name your own plugins and skills (`OTEL_LOG_TOOL_DETAILS=0` hides them)
* Improved removing a session in `claude agents`: the confirmation now says when its conversation is kept
* Improved sessions with many subagents on Linux: they hold far fewer files open and use less CPU
* Improved how fast many subagents start at once: they now share one `git status` read instead of each running their own
* Improved the speed of permission checks for shell commands that write files in bypass permissions mode
* Improved CPU use while more than 20 subagents run at once
* Improved long research turns on third-party providers: web searches now come back over time after a turn has used up its limit
* Improved resuming a conversation that moved to the background: the old copy now says so and shows the command that opens the newer one
* Improved exiting and ← with a warning when a running sandboxed command will lose network access
* Improved `/mcp` to say when a connected server needs a sign-in before it lists its tools
* Improved the error for a custom agent whose file was skipped: it now names the file and says why (anthropics/claude-code#11205)
* Improved hooks that Claude writes for you: `/update-config` now lists every hook event, its input fields and what each exit code does
* Improved the `/claude-api` skill's structured outputs guidance: code for Opus 5.6 and Sonnet 5.6 now retries when output doesn't match the schema
* Windows: Improved how fast the image paste key (Alt+V) pastes copied text, and fixed some pastes taking 5 seconds or more
* Improved the error when commands can't start because root owns a directory inside Claude Code's temp directory: it now names the directory and says how to fix it without deleting anything
* Improved WebFetch to give up after 10 seconds, instead of up to 30, when a site doesn't accept a connection. Setting `CLAUDE_CODE_WEBFETCH_SILENCE_MS` replaces this limit
* Improved auto mode on third-party providers: when Claude messages a running subagent, the safety check of the subagent's actions now also reads what you typed since it started
* Improved `claude -p` JSON output: `permission_denials` now lists each site that the sandbox blocked and nobody could be asked about
* Improved WebFetch's error for a host that the domain safety check refuses: it now says that Claude Code itself blocks the host and that the site was not contacted
* Improved startup to name a linked skill's folder that doesn't answer, instead of leaving the terminal blank (anthropics/claude-code#119262)
* Improved `claude mcp list` and `claude mcp get` to say when your claude.ai connectors couldn't be loaded
* Improved background MCP tasks to show the server's status message in `/tasks` while they run, and in place of the raw task ID when they complete
* Improved the `/` menu and `/help` to say when a skill or command's frontmatter couldn't be read, instead of only showing its first heading
* Improved `claude plugin uninstall` to say when the project's `.claude/settings.json` still enables the plugin, and how to disable it just for you
* Improved `/claude-api prompt-audit` to find schemas and missing retries that cause structured output problems on Opus 5.6 and Sonnet 5.6
* Improved auto mode in Claude Desktop with an organization's own provider or server: in a plan that Claude starts, connector tools you already allowed run after auto mode's check, without a prompt
* Improved PDFs over 20 MB with up to 10 pages in Claude Desktop, including its chats, with an organization's own model provider or server: Claude now sees their pages at the first read and also gets their text
* Improved what Claude is told when Apple's `python3` or Node's `fetch` fails behind the macOS sandbox's proxy
* Improved sandboxed Bazel on macOS: Claude is told to shut down the server it starts, which otherwise keeps your own builds offline
* Improved how often Claude notices that `head` cut a search short
* Improved screen reader mode: prompts for commands that delete or overwrite now name symbols that are easy to miss
* Windows: Improved the "Git Bash wasn't found" notice when started inside Git Bash with Git outside Program Files: it now shows in the terminal, names your `bash.exe`, and says how to switch to it
* Improved the error when Claude messages a background session by the id that `claude --bg` printed, after the session got a name: it now gives that name (anthropics/claude-code#89946)
* Improved `/claude-api hillclimb` and `build-eval` to suggest more test cases when repeat runs won't help, and to warn that the reported gain may run high
* Improved `/loop` in the Claude Desktop app: when cloud scheduled tasks aren't available, Claude now says that the loop ends with the session and that a scheduled task keeps running
* Improved WebFetch through an organization's own fetch tool: Claude is told whether a page is missing, refused or blocked, if the tool says so
* Improved what Claude is told when the macOS sandbox stops a Go server or test from listening on a local port
* Improved Gmail drafts: Claude is less likely to doubt that a file it attached is there
* Improved responsiveness at startup when a plugin defines thousands of MCP or language servers
* Improved `claude doctor` to name an invalid `CLAUDE_CODE_MAX_CONCURRENT_SUBAGENTS` or `CLAUDE_CODE_WORKFLOW_MAX_CONCURRENT_AGENTS` value
* Improved line charts: they now say why they are split into several plots, and you can ask Claude which lines go in each plot
* Improved Mermaid diagrams on published artifact pages to follow a light or dark `color-scheme` set on the page's body
* Improved start-up time in folders nested hundreds of levels deep
* Improved a mod's `Image` to draw its picture in WezTerm on macOS and Linux with fullscreen rendering, where it showed only its `alt` text
* \[VSCode] Improved memory use of long chats with many tool results in the new look
* \[VSCode] Improved CPU use in projects with many sessions while the new look's start screen is in view
* \[VSCode] Improved the panel's responsiveness and CPU use while a long-running subagent's transcript is open
* \[VSCode] Improved how deny rules, session settings and skills carry over when you return to an open session after continuing it in a terminal
* \[VSCode] Improved MCP calls: prompts that ask every time show their arguments, and some results leave out Claude Code's notes for Claude
* \[VSCode] Improved the first start after an extension update on macOS, which could still wait about 2 seconds for the system's malware scan
* \[VSCode] Improved how quickly slash commands appear while a busy window starts
* \[VSCode] Improved MCP tasks: the message box shows how many are running, the agent map shows each one's status, and the finish notice has no task id
* \[VSCode] Improved how permission prompts show files that are read through a symlink
* \[Claude Code on the web] Improved cloud sessions that watch a GitHub pull request: Claude now usually hears within seconds that its checks have passed; before, it could take up to three minutes
* \[Claude Code on the web] Improved the New session button on a cloud session that couldn't start: the new session's message box now usually has the text you had sent, instead of being empty
* \[Claude Code on the web] Improved scheduled task notifications: you can now also be told when a setting, such as your admin turning off scheduled tasks, keeps yours from running
* \[Claude Code on the web] Improved scheduled tasks that Claude creates in a session: if one is saved without the connectors Claude wanted for it, a card now often offers to add them
* \[Remote Control] Improved some error messages at claude.ai/code: they now point to the computer running your session when it loses its connection or goes to sleep
* \[Claude Tag] Improved large file support in Slack: Claude can now usually download much bigger files, such as long videos, instead of asking you to share a smaller version
* \[Claude Tag] Improved ongoing Slack threads: when a channel's memory changes, Claude is now often told to reread it, sometimes after a delay, so it's less likely to follow outdated or removed notes

**895 bug fixes**

* Fixed Claude deleting files in your home folder after a PowerShell command tried to use `$home` as a temporary variable: such commands are now refused (anthropics/claude-code#111755)
* Fixed a worktree and its git-ignored files being deleted without asking when you exit after `--continue`, `--resume` or `/resume` returned you to it
* Fixed uncommitted changes disappearing from the working tree in the Linux sandbox when git merge, rebase --autostash or checkout -m failed at an edited protected file
* Fixed Claude's `git add` staging a symlink where git ignores a folder of that name, which deleted the real folder on merge or pull (macOS, Linux); earlier commits aren't repaired
* Windows: Fixed Claude deleting files outside a Git worktree when removing one that links to them, with Git older than 2.54 (anthropics/claude-code#84162, anthropics/claude-code#106243)
* Fixed commands sent with a failed or refused `EnterWorktree` or `ExitWorktree` call running in the old folder, where they could wipe uncommitted work; they are now skipped
* Fixed conversations being deleted after 30 days, despite a longer `cleanupPeriodDays` in an organization's server-managed settings, once a member's login had expired or they had signed out
* Fixed a `kill` that hit `systemd --user`, or a `pkill -P`, in Claude's commands closing every app or your whole Linux desktop session (anthropics/claude-code#120183, anthropics/claude-code#117576)
* Fixed worktree removal, including the `cleanupPeriodDays` cleanup of old agent worktrees, sometimes deleting a worktree that another running Claude Code session was using
* Fixed `/exit` deleting files or commits that were saved in a clean worktree while Claude Code was shutting down
* Fixed `mktemp` failing in sandboxed Bash commands on macOS and Linux, which could make a command change or delete project files by mistake
* Fixed some cases of being signed out when the computer slept or the network was slow while your login was being refreshed, or when the refreshed login couldn't be saved right away, such as with a locked macOS Keychain or a full disk
* Fixed exiting a worktree silently deleting its git-ignored `.env` file: interactive sessions now keep a copy and say where
* Fixed the automatic cleanup deleting your own old files from folders such as `backups`, `logs` and `tasks` in `~/.claude` or `CLAUDE_CONFIG_DIR`, unless your organization manages retention
* Fixed `~/.claude.json` being damaged by a quit mid-save
* Fixed every request failing on Microsoft Foundry and behind a custom base URL for organizations configured for HIPAA
* Fixed resumed sessions losing earlier messages after a message failed to save, including when the computer ran out of memory while saving a large edit, image, PDF or hook output
* Fixed conversations being deleted after 30 days despite a longer server-managed `cleanupPeriodDays` when the server was unreachable, or in `claude agents` with telemetry off; they aren't restored
* Fixed cases in which Claude Code still sent usage data or error reports after you had opted out (the lines right below say which)
* Fixed open sessions ignoring an organization's telemetry opt-out in server-managed settings after a sign-in in another window
* Fixed telemetry that an Enterprise Admin Console organization blocks being sent with `--bare` or a locked keychain
* Fixed telemetry and error reporting opt-outs being ignored when their settings file isn't valid JSON, or when `--settings` has an invalid value
* Fixed commands such as `claude --bg` sending usage events despite an opt-out in server-managed settings, when the saved settings were over a day old or the login had expired
* Fixed the agents view, `--bare` sessions, running sessions and other long-running commands ignoring a telemetry opt-out such as `DISABLE_TELEMETRY` saved in settings while they ran
* Fixed the background service sending usage events after an opt-out such as `DISABLE_TELEMETRY` was saved in settings or set in the project's settings, when the project selected a provider such as Bedrock, or when a session with telemetry off used it
* Fixed a session's cost and token totals being sent at the next launch when that session had telemetry turned off, such as with `DISABLE_TELEMETRY`, or used Bedrock, Vertex or Foundry
* Fixed self-hosted runner and Claude Desktop sessions started with `DO_NOT_TRACK=0` or an empty `DISABLE_TELEMETRY` ignoring a telemetry opt-out in managed or user settings at startup
* Fixed background sessions sending usage events when the shell that started them had opted out of telemetry
* Fixed Claude Code sending telemetry despite your shell's opt-out, such as `DISABLE_TELEMETRY`, when run by a background shell command (`claude --bg --exec`, or `!` in `claude agents`)
* Fixed background sessions started from a Claude Desktop session on a third-party provider not following `DISABLE_TELEMETRY` and `CLAUDE_CODE_DISABLE_NONESSENTIAL_TRAFFIC`
* Fixed the `claude --bg` command sending its own usage events when `--settings` set an opt-out such as `DISABLE_TELEMETRY` or `DO_NOT_TRACK`, or selected a provider such as Bedrock
* Fixed the background service sending its own error reports when `DISABLE_ERROR_REPORTING` is set in project settings or a `--settings` file
* Fixed `claude --worktree --tmux` sending usage events, usage metrics and error reports despite your shell's opt-out, such as `DISABLE_TELEMETRY`, when tmux was already running
* Fixed the next launch reporting a crashed terminal session even though that session had telemetry off
* Fixed `claude attach` and `claude agents` later sending a usage event about a background session that you attached to with telemetry off, or on Bedrock, Vertex or Foundry
* Fixed `/logout` from a Claude apps gateway sending a usage event to Anthropic
* Fixed removing a marketplace deleting your own commits and edits in its git clone; the clone now moves to `~/.claude/plugins/.trash`
* Fixed old conversations occasionally being deleted despite a longer `cleanupPeriodDays` after a settings file was briefly missing or empty
* Fixed Windows PowerShell 5.1 commands deleting extra files because `Get-ChildItem -LiteralPath` ignores `-Include` and `-Exclude`: they are now refused so Claude can rewrite them
* Fixed `git clean` in the Linux sandbox deleting globally ignored files when your read deny covers `~/` or `~/.config`: commands can now read your global git ignore file
* Fixed Claude saying that tests, a build or a linter passed when `| tail`, `| tee` or `| grep` hid the failure
* Fixed MCP servers from plugins asking you to sign in again after a plugin update that changed a version header; after this update, sign in to those servers once more with `/mcp`, including where unattended jobs use them
* Fixed `/rewind` deleting files created before the chosen prompt in a `/fork` session that had restarted and was then opened with `--resume`
* Fixed Claude overwriting your saved changes to an @-mentioned file after you resume the session
* Fixed `claude plugin marketplace remove` and `/plugin` deleting your own folder in `~/.claude/plugins/marketplaces`; it now moves to `~/.claude/plugins/.trash` and the path is shown
* Fixed a native install's auto-updates stopping after an npm copy of Claude Code updated itself; if yours have stopped, run `~/.local/bin/claude update` once (on Windows, in PowerShell)
* Fixed skills and plugins synced from claude.ai being moved to the trash on some network file systems, and files added to a synced skill's folder being lost when it was repaired or reused
* Fixed requests failing behind the Claude apps gateway on Bedrock when a model rejects `xhigh` or `max` effort; they now run at a lower level. Update the gateway before Claude Code: behind an older gateway these requests fail, now also for custom model names, until you run `/effort high`
* Fixed being signed out of a Claude apps gateway when several Claude Code sessions started at once, or when a sleeping laptop woke briefly while the sign-in was being renewed
* Fixed messages you sent while Claude was working being lost when Claude Code was killed; after a resume, press ↑ to bring them back
* Fixed sandboxed `git stash` on Linux stopping halfway and leaving uncommitted changes out of your files when a protected file such as `.vscode/launch.json` had changed
* Fixed a WorktreeRemove hook run by Claude Desktop being able to delete the files of a disk or network folder mounted inside the worktree
* Fixed Claude's `pkill` commands on macOS closing unrelated apps when an option came after the pattern or the pattern was `cat` (anthropics/claude-code#100684)
* Fixed shell commands possibly losing files in a repository on a network share on Linux and WSL, in the Claude desktop app's Code tab on a third-party provider
* Windows: Fixed `/rewind` and settings saves emptying a file that another program had locked; files already emptied aren't repaired
* Fixed rewinding deleting or reverting files that a command changed while they were still being backed up
* Fixed the reports that you send with `/feedback` including the whole text of files that Claude edited, and prompts that a hook had blocked
* Fixed `git commit` with paths on macOS, and `git commit -a` in the Linux sandbox, recording files as deleted when a deny rule hides them or their folder from sandboxed commands
* Fixed telemetry being lost when a collector address in the Enterprise Admin Console ends in `/v1/logs`; collectors set up for `/v1/logs/v1/logs` must now accept `/v1/logs`
* Fixed Write and NotebookEdit silently dropping or changing characters that Claude can't see, such as custom letters in Japanese names, icon-font symbols and no-break spaces
* Fixed expired logins that couldn't be renewed after another program had renewed them, so that people had to run `/login` again (anthropics/claude-code#113803)
* Fixed every message failing when a gateway or cloud provider doesn't know an effort level such as xhigh: Claude Code now uses a lower level and says so
* Fixed edits often failing in files indented with tabs on Haiku 5.5 and Sonnet 5.5
* Fixed auto-compaction and `/compact` failing with "summarization produced empty response" when the model called a tool or wrote no text instead of a summary
* Fixed locked worktrees being removed by background session deletion or automatic cleanup when git failed to list the repository's worktrees
* Fixed OpenTelemetry `user_prompt` events and interaction spans recording the input and output of Monitor and background tool calls without `OTEL_LOG_TOOL_DETAILS` and `OTEL_LOG_TOOL_CONTENT`
* Fixed `claude agents --json` sometimes signing you out when your login was due for renewal
* Fixed sandboxed `git clean` sometimes deleting files inside a nested repository on Linux with git older than 2.24
* Windows: Fixed a worktree being removed as unchanged when its only new files had very long paths
* Fixed git in the macOS sandbox deleting, adding or stashing files that only your global git ignore file lists, when a sandbox rule hides that file's folder
* Fixed Claude being told that `sed -i` had modified a file when it matched nothing, which could make Claude report an edit that never happened
* Fixed saving a setting deleting fields that only a newer version knows, such as ones inside hooks, and deleting a marketplace from `settings.json` when its name, or the path of its command, had non-English letters
* Fixed every later turn failing when a refused request was retried on a model that the account or gateway doesn't serve
* Fixed Claude replacing a `MEMORY.md` that another session created after the current session started, which lost that session's entries
* Fixed conversations in which every message and `/compact` failed with "Tool reference '…' not found in available tools"
* Fixed Claude sometimes resuming work you had stopped after the session restarted, or when you had sent another message during that work
* Fixed `/feedback` reports and shared transcripts including the text of queued messages that you took back before they were sent
* Fixed resumed sessions leaving out the latest messages after a crash that followed a failed save
* Fixed a message typed while a tool was running being sent as part of the tool's output on models before Opus 4.8, and during browser or computer use behind some LLM gateways
* Fixed auto memory turning back on when a session started with `CLAUDE_CODE_DISABLE_AUTO_MEMORY=1` moved to the background
* Fixed a resumed session missing its latest turns when it was open in two windows and the idle one was closed last
* Fixed auto mode refusing actions, and `/model` failing with "Unable to validate model", behind LLM gateways that stream replies unless the request says `stream: false`
* Fixed auto-compaction starting over or failing after 10 minutes while a long summary was still being written
* Fixed Edit's "replace all" reporting success while it skipped text that looks the same but is stored differently, such as a French price with a no-break space or a Bengali, Japanese or Korean name
* Fixed a settings file with a syntax error sometimes being replaced when an editor saved it just as Claude Code read it
* Fixed Claude waiting forever in interactive sessions for a server, build or file after the program it was waiting on crashed or froze
* Fixed `/plan` typed while Claude is working letting the next message edit files before plan mode started
* Fixed a login screen appearing while Claude's sign-in service was briefly unavailable, and spaced out token refresh retries
* Fixed an @-mentioned file not reaching Claude, and Claude overwriting your saved edit, when you resend a prompt that a UserPromptSubmit hook blocked
* Fixed Claude Code staying locked out after an admin removed a server-managed `requiredMinimumVersion` or `requiredMaximumVersion`; a refused start now refreshes the settings for the next one
* Fixed 401s written by a proxy or gateway renewing your login on each model call, which revoked the token your other sessions were using
* Fixed every message failing with an API error after a PostToolUse hook returned a badly shaped output for an MCP tool
* Fixed Claude sometimes repeating an action, such as sending a message, when the connected app that runs the tool did not answer in time
* Fixed gh, Helm 4, Bazelisk, uv and other tools failing on certificates in the macOS sandbox. Sandboxed commands now get a file of the certificates that the Mac trusts
* Fixed Claude Code refusing to start on Linux and WSL when root owns its temp directory (Docker can cause this): it now uses another one, except in Claude Desktop or with `CLAUDE_CODE_TMPDIR` set
* Fixed Claude's last message and open tool call missing from the transcript file while a question or permission prompt waits, and lost if the terminal closes then (anthropics/claude-code#58463)
* Fixed the `claude` command going missing from npm installs on Windows when the computer slept during an auto-update
* Fixed long replies on Amazon Bedrock being cut off after 5 minutes while the server was still sending keep-alive pings
* Fixed a resumed conversation dropping or reordering saved messages next to one that failed to save
* Fixed a long paste not being sent after you typed or pasted with the cursor inside its placeholder
* Fixed Edit and Write removing spaces and tabs at the ends of lines Claude wrote, which could join two words
* Fixed cloud sessions changing or deleting the wrong cell in Jupyter notebooks without cell IDs when one reply held several notebook calls
* Fixed a false "Login expired" error when several sessions wake from sleep during a login renewal
* Fixed sandboxed commands on macOS and Linux ignoring `!` exceptions in `Read` deny rules, such as `Read(!.env.example)` after `Read(.env*)`
* Fixed `isolation: "worktree"` subagents continuing in your checkout after you allow a site the sandbox blocked; files already changed aren't repaired
* Fixed sessions sent to the background with `/fork`, `/background` or ← restarting and using quota after their processes were killed with `kill -9`
* Fixed the automatic recap charging for the whole conversation after Esc, a slow reply, a plan mode switch or an effort change
* Fixed the task reminder resending every task in full, which filled the context and forced frequent compaction on large task lists (anthropics/claude-code#103442)
* Fixed turns failing when the model briefly errors or is overloaded and the `--fallback-model` or `fallbackModel` entry isn't available to you: the turn now goes back to its own model
* Fixed `.claude/settings.local.json` and `.mcp.json` being created read-only on Linux while a sandboxed command was running; files already read-only need `chmod u+w`
* Fixed Claude reporting no lint or test errors when a project's or user's PostToolUse command hook had timed out after an edit
* Fixed Claude sometimes taking the first 2,000 lines of an @-mentioned file for the whole file
* Fixed conversations on Amazon Bedrock that kept failing with "API Error: 400 1 validation error detected" after a large PDF or many images
* Fixed a sign-in logging you out when a proxy answered it with its own page
* Fixed git in the Linux sandbox committing a masked credentials file's fake value
* Fixed queued tool calls still running after you denied an earlier one in an app
* Fixed a failed Console sign-in ending your earlier login when `~/.config/anthropic` is read-only
* Fixed Console sign-ins without an API key failing behind an `ANTHROPIC_BASE_URL` gateway once their token expired; `platform.claude.com` must be reachable
* Windows: Fixed Bash commands like `timeout 60 npm test` occasionally closing an unrelated program when the time limit expired
* Fixed Claude Code failing to start or run commands on macOS when `/tmp` isn't writable, such as inside another tool's sandbox. It now uses `TMPDIR`
* Fixed conversations that hold citable web pages failing on every message behind a gateway that answers search result blocks with a 400 or 422
* Fixed `~/.bash_history` being cut to 500 lines when Claude started an interactive bash that skips `~/.bashrc`, such as `bash --norc -i`
* Fixed `/rewind` sometimes leaving Claude's edit in a file whose drive was slow to answer
* Fixed sessions getting stuck on Bedrock, Vertex, Foundry and gateways when a flagged message's fallback model has no quota or is down
* Fixed resumed sessions losing the summary of earlier messages when the first message after a compaction was never saved
* Fixed tool calls that Claude put after a `sleep` of 20 seconds or more running before the sleep ended, which could show Claude an outdated state
* Fixed Claude not knowing about files you edited between `/compact` and your next message
* Fixed a Bash or PowerShell command's `cd` being silently dropped when it finished just after moving to the background, so the next command ran in the wrong directory
* Fixed Claude reading an MCP tool's list as one run-together value, such as IDs 4821 and 977 as 4821977, when each entry is its own text block
* Fixed a plugin update taking a version whose plugin.json doesn't load, which left new sessions without the plugin's skills, hooks and servers
* Fixed `Stop` hooks running before the last reply was saved to the transcript, which made plugins like ralph-loop quit after one turn (anthropics/claude-code#81825)
* Fixed `claude plugin marketplace remove` and `/plugin` reporting success when a settings file couldn't be saved, after which the plugins came back without their data and secrets
* Fixed `/code-review --fix` and `--comment` going on to edit or post after you told a paused review to stop
* Fixed turns failing behind an LLM gateway (`ANTHROPIC_BASE_URL`) whose 403 doesn't name the model it closes to you: the `--fallback-model` or `fallbackModel` entry is now used
* Fixed daily and weekly scheduled tasks almost always running exactly 30 minutes late; they now spread over those 30 minutes, so existing ones start earlier
* Fixed Grep not telling Claude when its results were cut off, which could leave files out of an answer
* Fixed `grep` in the Bash tool silently searching only the top level of a folder given without `-r` on macOS and Linux; with the sandbox off, the result now says that subdirectories were not searched
* Fixed subagents in auto mode resending an earlier report when they answered a follow-up, and handing back unfinished work after a pause
* Fixed `--resume` saying "No conversation found" when a session's saved file exists but can't be opened. On Windows, it now waits a few seconds for the file first
* Fixed long conversations losing their images when Amazon Bedrock, Google Cloud, Microsoft Foundry or a gateway refuses a request for its size: only the oldest images are now left out
* Fixed Bedrock requests ignoring AWS access keys named in an uncommitted `.claude/settings.local.json`. If they are only for commands, set `AWS_PROFILE` in the environment
* Fixed conversations with more than 100 images failing on every turn when the provider or gateway refuses that many; the oldest images are now dropped and the request is retried
* Fixed `claude --resume` and `claude --continue` not finding a session that crashed inside a worktree
* Fixed changes typed in the VS Code diff being silently lost when the edit was approved from another device: a warning now says they were left out
* Fixed Claude copying `Co-Authored-By` lines from earlier commits, and in cloud, Remote Control and PowerShell sessions, when `attribution` or `includeCoAuthoredBy` turns them off (anthropics/claude-code#4287)
* Fixed npm, pnpm and Yarn 1 failing to reach allowed registries from sandboxed commands in cloud sessions
* Fixed Opus 5 and Sonnet 5 still thinking after you turn thinking off on Amazon Bedrock, Google Cloud's Vertex AI, Microsoft Foundry and other third-party providers
* Fixed long replies on Vertex AI, Foundry and LLM gateways being cut off repeatedly after a broken stream when `API_TIMEOUT_MS` is above 5 minutes, as it is in Claude Desktop
* Fixed reopened VS Code sessions not showing earlier messages after some were never saved
* Fixed Bash commands sometimes running in the wrong folder when `.bashrc`, `.zshenv` or a `BASH_ENV` script changes directory
* Fixed remote MCP servers staying without tools for the whole session after their tool list failed once
* Fixed the terminal ignoring "Enable tool search" (`toolSearchEnabled`) from the Enterprise admin console. At your organization's gateway, tool search is now on unless an admin turns it off
* Fixed the footer and `/status` still naming HIPAA when prompts use another account's login, API key or token, an `apiKeyHelper` or `ANTHROPIC_BASE_URL`; feature limits still last until exit
* Fixed Claude Code no longer replying after a few prompts when a file it edited is on a network share that went down
* Fixed Claude not remembering your answer to an auto mode question after a cloud session restarted, or after you reopen a session or use `/cd` or `/branch`
* Fixed compaction leaving your later messages out of the summary when a conversation's PDFs were too long for the context window
* Fixed resuming a session undoing a `/rewind` that went past a compaction, which brought back the summary or the removed turns
* Fixed session transcripts growing by gigabytes when an app keeps sending prompts while every request fails
* Fixed a session's scheduled tasks and `/loop` wakeups being lost when they came due while the laptop was asleep and offline, except on Vertex AI
* Fixed HTTP MCP servers that refuse the newest protocol version with a plain HTTP 400 never connecting, and their web page being shown as raw HTML (anthropics/claude-code#116260)
* Fixed `git add` staging files as deleted and `git stash` being refused in the sandbox on Linux machines that run on gVisor
* Fixed auto mode's safety check not seeing your messages when a subagent started before you switched to auto mode
* Fixed subagents with `memory` replacing a note they hadn't read, or dropping `MEMORY.md` lines that a parallel run had added
* Fixed a worktree session resuming empty if you quit it in one terminal, then canceled `/exit` in another before quitting there
* Fixed Claude saying that something is not on a web page when WebFetch had read only the first 1 MB of it
* Fixed `--continue`, `/resume` and `/team-onboarding` using another project's conversations when both folders had non-English names, such as `网店` and `记账`
* Fixed chats getting stuck on an API error behind gateways that answer 422 "unknown variant `tool_addition`" when a tool becomes available mid-chat
* Fixed long cloud sessions giving Claude hundreds of old messages again after a restart, which made some requests much larger (anthropics/claude-code#120098)
* Fixed many cases in which a `Stop` hook that reads the transcript missed the last reply in the terminal
* Fixed hook-deferred tool calls running on `--resume` before Claude saw that an earlier call in the same response was refused
* Fixed Claude going ahead when you skipped one of its questions and left the others unanswered
* Fixed `git add -A`, `git status`, `git commit` and `git ls-files` failing on or listing the sandbox's placeholder files as untracked in sandboxed commands on Linux, including commands that also set a variable
* Fixed `claude mcp add <name> <url>` typed without `--transport` saving a server that can't start; it now adds an HTTP server
* Fixed plugins from npm failing to install or update on npm 12 (`EALLOWREMOTE`) (anthropics/claude-code#98362)
* Fixed compaction, WebFetch and `/btw` failing with "Connection lost mid-response" instead of retrying when the connection dropped after the model had finished thinking
* Fixed commands that read background task output on macOS sometimes copying their own output until they were stopped at 5 GB
* Fixed MCP tool results being discarded over a null field such as `annotations`, and Claude repeating "(no content)", on Bedrock, Vertex and Foundry
* Windows: Fixed file edits failing with "EEXIST: file already exists" in Claude Desktop when a folder in AppData links to one outside it
* Fixed `claude install` turning auto-updates back on when you had set `autoUpdates: false` in `~/.claude.json`
* Fixed sessions started in a git worktree failing to resume once after Claude switched to another worktree and back
* Fixed voice dictation losing the recording when it was stopped before a slow connection opened; the words now land in the prompt unsent
* Fixed a yes to usage credits counting for another organization if you signed in to it in another window before answering
* Fixed Edit changing Windows line endings (CRLF) to LF in files with a very long first line, such as minified code, CSV or one-line JSON
* Fixed sessions getting stuck when neither a flagged message's fallback model nor a model from `--fallback-model` or `fallbackModel` can answer
* Fixed a wait of several minutes, or every later turn failing, when a gateway denies the fallback model with a 401 or 403 after a refusal
* Fixed later messages being flagged too after declining to switch models for a flagged message
* Fixed `--continue` and `--resume` staying on the fallback model when it had finished the last turn because of an overload or server error
* Fixed Bash commands with a heredoc or `<` hanging until their timeout when a step waits for input, like a `cp -i` prompt: on Linux and macOS, most now move to the background after about 10 seconds
* Fixed Agent SDK apps and the GitHub Action needing approval for read-only Bash commands such as `echo $HOME`, `TZ=UTC date` and `[ -f a.txt ] && cat a.txt`
* Fixed `/compact` failing in conversations with many images or PDFs when a slow network or a proxy drops the large upload
* Fixed Claude Code freezing past a Bash command's timeout when the command names a file on a drive that stopped responding (anthropics/claude-code#113152)
* Fixed Esc silently stopping a command that had moved to the background: the terminal now says so at permission prompts and during replies
* Windows: Fixed background Bash commands such as `npm run dev` sometimes continuing to run after Claude Code exits
* Fixed queued messages waiting a minute after every reply in `-p`, SDK and desktop app sessions while a plugin kept a single process or request open
* Fixed sessions on a regional Amazon Bedrock inference profile switching to a profile outside that region after a flagged message
* Fixed AWS SSO sign-in asking for a new login each time the token ran out, on networks where only the proxy reaches AWS
* Fixed `claude /login` on a new install asking you to sign in again right after setup
* Fixed sandboxed commands in Claude Desktop's Code tab on macOS and Linux not getting variables that your shell files export, such as a private `PIP_INDEX_URL` in `~/.zshrc`
* Fixed plugins newly enabled in managed settings taking up to three sessions to load in the terminal and VS Code
* Fixed LSP plugins from older installs loading with no language server, which `claude plugin update` could not repair
* Fixed startup asking for your SSH key (for example in 1Password) when fetching the public official plugin marketplace from GitHub (anthropics/claude-code#14485)
* Fixed `--worktree` sessions missing the project's `.claude/rules` when that folder is uncommitted or gitignored
* Fixed old language server errors in build files, such as Maven's `pom.xml`, filling the context turn after turn and hiding errors from Claude's edits
* Fixed language servers reporting false import errors for files that Claude created or renamed during the session
* Fixed `/loop` and scheduled tasks that repeat at least hourly running twice in a row when the computer wakes from sleep
* Fixed startup failing, or text arriving garbled, in WSL when managed settings in the Windows registry contain Japanese, Chinese or Korean text
* Fixed shell output above Claude Code being erased at startup in some terminals outside fullscreen mode
* Fixed Claude calling the wrong MCP server, or reading its resources, when two servers had non-English names of the same length, such as `测试库` and `生产库`
* Fixed a conversation disappearing from `--resume` and `--continue` again after it was reopened once its worktree had been deleted
* Fixed agent teammates in iTerm2 split panes on macOS sometimes never starting, which left the lead waiting forever (anthropics/claude-code#109659)
* Fixed `/desktop` on an API key giving the copied session the same plan file as the original, so a plan made in one replaced the other's
* Fixed terminal setup in Terminal.app stopping the Option key from typing `@`, `#`, `{` or `ą` on non-US keyboards; if it already has, run `/terminal-setup` again to undo it
* Windows: Fixed removing a worktree, including one made by a `WorktreeCreate` hook, failing or leaving it on disk while an MCP server, language server or background shell runs in it, which could leave a broken folder and a branch behind (anthropics/claude-code#119063)
* Fixed a message sent while a plan was being approved with "clear context" getting lost when a SessionStart or SessionEnd hook ran
* Fixed `claude -p --resume` and `--continue` silently switching models when settings block the saved one; text output now warns on stderr (on Windows, only in a terminal)
* Fixed a failed save on a full NFS drive cutting the end off a settings file or `.mcp.json` for sandbox users on Linux
* Fixed the Team and Enterprise startup error telling IT to allow only two paths, which could leave prompts blocked: it now names all of api.anthropic.com
* Fixed Claude's `grep` failing on patterns such as `import {` and `.{0,100}word.{0,100}` on macOS and Linux
* Windows: Fixed MCP servers failing to connect or sign in, with `InvalidHTTPResponse` or a timeout, when some antivirus software rewrites their responses
* Fixed Console sign-ins without an API key: logging out now tries again when Anthropic can't be reached and tells you where to end the sign-in yourself, and Claude Code asks you to sign in instead of retrying for minutes after a sign-out elsewhere
* Fixed Bash commands still failing in sessions where `SessionStart` hooks had already filled `CLAUDE_ENV_FILE` with copies of the same lines: resuming one now removes the extra copies
* Fixed full model IDs such as `claude-opus-5` failing behind an `ANTHROPIC_BASE_URL` gateway with its own model names: the matching `ANTHROPIC_DEFAULT_*_MODEL` from your settings is now sent
* Fixed the `sonnet` and `opus` aliases failing with "Failed to authenticate" in Claude Desktop when an LLM gateway returns 403 for the newest model. They now use the previous model
* Fixed user-scope MCP servers disconnecting after the first turn in some Claude Desktop sessions (anthropics/claude-code#118586)
* Fixed voice dictation losing the last words when Enter was pressed right after speaking; Enter now waits briefly for the final text
* Fixed Claude forgetting some messages when a cloud session restarted after compacting with a summary that was prepared much earlier
* Fixed unusable OpenTelemetry settings for metrics, logs, or traces also stopping the export of the other two
* Fixed browser sign-in, including for MCP servers, stopping at HTTP 431 when the browser has more than 16 KB of cookies for localhost
* Fixed plugins being switched off in desktop app sessions on macOS when the Mac was under heavy load
* Fixed the end of a long `AGENTS.md` in a subfolder never loading in local sessions after Claude read only its first page
* Fixed one way that `claude -p` could loop forever, when a `Stop` hook or `/goal` keeps blocking and tool calls are denied: it now exits 1 (0 with `stream-json`) after nine blocks
* Fixed quick replies making up details of an answer that Claude was still writing
* Fixed Stop being ignored when a slow connection delivered it together with a quick second message
* Fixed some turns on Bedrock, Vertex, Foundry and Claude Platform ending with an apology instead of switching to the fallback model after a safeguard flags a message
* Fixed resumed sessions repeating a step that had already finished, where feature flags aren't fetched
* Windows: Fixed a subfolder's `CLAUDE.md`, `AGENTS.md` and path-scoped rules not loading when a file's path spelled the project folder in another letter case (anthropics/claude-code#120492, anthropics/claude-code#119239)
* Fixed a self-hosted runner's turn hanging on a cloud provider or gateway when a flagged message's fallback model has no quota; it now ends after 10 minutes
* Fixed a background agent's steps disappearing in the desktop app and on the web when you rewind the conversation while it runs
* Fixed tool calls queued behind a running command or subagent starting on its unfinished results when you moved it to the background with Ctrl+B (anthropics/claude-code#119144)
* Fixed shell commands being moved to the background or stopped as timed out when a computer woke from sleep before their time limit was used up
* Fixed Agent SDK apps and the GitHub Action needing approval for read-only Bash commands with comments, a trailing `;`, `[a-z]` ranges, non-ASCII letters or, except on Windows, several lines
* Fixed Claude often pausing to ask, after you pressed Stop, when your next message added to the work or gave a helpful detail
* Fixed claude.ai connectors not loading on slow connections where requests take 5 to 10 seconds
* Fixed claude.ai connectors staying missing in VS Code, Agent SDK and `claude -p` sessions after a brief network failure at startup: Claude Code now tries again in the background
* Windows: Fixed Claude Code taking minutes to start when `permissions.additionalDirectories` in your user or project settings lists a folder on a drive that isn't responding (anthropics/claude-code#69769)
* Fixed Claude being given a partial or empty copy of a very long message after saving it was interrupted, such as by a full disk
* Fixed background commands stopping without warning when Claude Desktop updated twice with no message sent in between
* Fixed screenshots and other images no longer being saved as files in long cloud sessions after 128 MiB; the limit is now 2 GiB
* Fixed Ctrl+U and Ctrl+K leaving part of a long secret in masked fields, such as in `/plugin configure`, to be saved with its replacement; secrets already saved that way aren't repaired
* Fixed background sessions on Bedrock, Vertex and other cloud providers not sending `ANTHROPIC_CUSTOM_HEADERS`, such as a guardrail's
* Fixed subagents and sessions on Haiku failing behind an LLM gateway that has Haiku 4.5 but not Haiku 5.5
* Fixed Claude's plan going back to an earlier version than the one you approved when a session on a self-hosted runner continued on a new machine
* Fixed Claude losing access to folders in `permissions.additionalDirectories` in worktree sessions after another setting was saved
* Fixed Claude Desktop's Code tab and the VS Code extension waiting up to 2 seconds before every message after the first while an MCP server doesn't respond, when tool search is off
* Fixed `/doctor` reading and editing the default profile's settings and `~/.claude.json` when `CLAUDE_CONFIG_DIR` is set; edits that it already made aren't undone
* Fixed Claude not being told that an MCP tool call may have run when a remote server closed the connection without answering (anthropics/claude-code#120483)
* Fixed `claude -p --output-format json` printing nothing to stdout when Claude Code refuses to start over a broken settings file or a sandbox that can't run
* Fixed language server errors arriving a turn late instead of with the result of the edit that caused them (anthropics/claude-code#93321)
* Fixed Edit and Write failing with "ENOENT: fchmod" on existing files in VM shared folders (anthropics/claude-code#73386)
* Fixed Esc not returning your unanswered message to the prompt after a background hook failed
* Fixed `/status` showing another account's email and organization when a session is signed in with a different login than the one last saved
* Fixed background subagents forgetting their loaded skills when their conversation was compacted after they had waited for a background command
* Fixed a background subagent reading old or missing files when a `SendMessage` arrived before the command that writes them had finished
* Fixed messages that start with a built-in command's name, such as "/help me read this log", never reaching Claude in `claude -p` and the Agent SDK with `--disable-slash-commands`
* Fixed `/code-review` taking in other people's landed commits in a fork whose own main is old (with an `upstream` remote) and in clones with no `origin/HEAD` (anthropics/claude-code#63048)
* Windows: Fixed foreground Bash commands failing with `fatal error - add_item` when Git Bash crashed before running them
* Fixed your own and your organization's agents, skills, commands, and output styles not loading when a project folder gives an I/O error, such as on a disconnected network drive
* Fixed an edited message's old words coming back to Claude after a restart, when the conversation had been compacted just before
* Fixed session transcripts storing extra copies of images and PDFs, such as from the Read tool or when Claude reads several at once, which wasted disk space (anthropics/claude-code#120282)
* Fixed Claude not warning that a sandboxed `git pull` had set uncommitted edits aside when git was set to a language other than English
* Fixed Claude Desktop's Code tab giving Claude an MCP server's tools twice when a claude.ai connector has the same URL, and dropping a project's MCP servers after Claude entered a git worktree (anthropics/claude-code#118053)
* Fixed workflows named in a non-English alphabet, such as `週報`, all being saved to the same `workflow.js` file
* Fixed WebFetch returning only a page's title when the page starts with more than 1 MB of styles or scripts
* Fixed Hebrew and Arabic text being drawn out of order in Windows terminals and VS Code's terminal: in shell commands, permission prompts, slash commands, diffs, file previews and code blocks
* Windows: Fixed some Bash commands hanging for 15 seconds and then failing when Git Bash was slow to start
* Fixed Bash commands failing in a resumed session after an async `SessionStart` hook left NUL bytes in `CLAUDE_ENV_FILE`
* Fixed `git stash -u` failing in sandboxed commands on Linux
* Fixed `sandbox.filesystem.allowRead` in managed settings removing write access in projects that set `sandbox.filesystem.disabled`
* Fixed background sessions on macOS sometimes cutting Claude Code off from the local network
* Fixed Code sessions in Claude Desktop using a global MCP server in place of the project's server of the same name or one disabled for the project, and reconnecting an edited MCP server from `.mcp.json` with its old settings
* Fixed an SDK session whose main agent has `model: sonnet` starting on Opus when your organization allows Sonnet 5.5 but not 5.6 (Amazon Bedrock is unchanged)
* Fixed the TypeScript language server keeping a CPU core busy indefinitely on Windows after a subagent's worktree was removed
* Linux: Fixed `pkill -f` in Bash commands ending its own shell where bash isn't in `/bin` or `/usr/bin`, as on NixOS
* Fixed freezes with very long input: a Grep glob with a long run of unclosed brackets, moving by word or vim counts in a long prompt, pasting a long terminal escape sequence, or a prompt with a long run of dots
* Fixed `claude -p` exiting at Claude's first tool call when the `--permission-prompt-tool` server was still connecting: the call now waits up to 10 seconds, and the error gives the server's status
* Fixed `claude mcp remove` signing you out of an MCP server that you still have in user or local scope, including in another project
* Fixed a connector tool call occasionally returning an earlier call's result after a restart or reconnect, in cloud sessions and with claude.ai connectors
* Fixed Cowork cloud tasks reporting a file as saved to your computer when its previous version was still there (anthropics/claude-code#93482)
* Fixed running sessions not applying managed settings from a folder created after they started
* Fixed Yarn 4.5.3+ and pre-commit failing in the sandbox, even for allowed sites
* Windows: Fixed Write failing with an EPERM error in the root of a drive or network share, such as `D:\notes.txt` (anthropics/claude-code#41465)
* Fixed Send now (Ctrl+Enter) starting the next queued tool call before Claude read your message
* Fixed Claude asking instead of cancelling when you asked it mid-turn to cancel something and then pressed Stop
* Fixed Stop taking up to a minute to count while Claude Code checks whether another model is available
* Fixed background sessions on macOS being ended while macOS asks for access to Documents, Desktop or Downloads, where feature flags aren't available
* Fixed skills in a repository's subfolders not loading when a host starts Claude Code with the repository as its project folder
* Fixed "Show older messages" in VS Code never ending in some sessions
* Fixed some cases of rewound messages showing again, and older messages going missing, when scrolling up in a reopened fullscreen session that was compacted
* Fixed a `/fork` copy running an earlier prompt again when it was opened after its saved conversation was gone
* Fixed long Bash commands being refused on Windows when the shell reads a login profile or `BASH_ENV` script first
* Fixed a message sent in the terminal as a turn starts (such as during a `SessionStart` or `UserPromptSubmit` hook), and later ones, waiting until the turn ends (anthropics/claude-code#116599)
* Fixed tool search not finding words in MCP tool descriptions that begin or end with an accented letter, or are in Chinese, Russian, Arabic or another non-Latin script (anthropics/claude-code#122558)
* Fixed plan mode offering an old plan for approval again when Claude had written the new plan somewhere else (anthropics/claude-code#12505)
* Fixed Claude sometimes moving to another session's worktree when it left one in a restored session of the desktop app's Code tab
* Fixed the question about an action that auto mode blocked coming late or never when `/compact` was queued behind it
* Fixed Claude getting an empty error when a new message interrupts a tool call in auto mode
* Windows: Fixed commands continuing to run and SessionEnd hooks being skipped after stopping `claude remote-control` with Ctrl+C or by closing its window
* Fixed images from MCP tools silently getting no file when saving failed or a cloud session reached its limit; Claude is now told that the image was not saved, and why
* Fixed interactive `--from-pr` also running `startup` SessionStart hooks, which could rename the session (old names aren't restored); hooks matching only `startup` no longer run there
* Fixed restarted background sessions running a first prompt withdrawn with Esc, when a `SessionStart` hook had printed output
* Fixed send now (`ctrl+enter`, `ctrl+x ctrl+s`) doing nothing while a `Stop` hook was running: the queued message now goes out at once, and the hook runs again after the next reply
* Fixed `ultrathink` losing its higher effort level when you send a second message before Claude starts answering
* Fixed a resumed `--agent` session switching from the agent's model to your default model
* Windows: Fixed Ctrl+V not attaching a copied screenshot in VS Code's terminal and recent versions of Windows Terminal, and right-click not attaching one in fullscreen
* Fixed `git clean -fdx` and `git clean -fdX` failing in the Linux sandbox over files that the sandbox holds in place
* Fixed an endless `Stop` hook loop where every round has a denied tool call and otherwise only reads
* Fixed Claude taking a command that still runs in the background for a finished one when a `PostToolUse` hook in your settings gave its result
* Fixed an MCP tool's whole result being refused for one malformed content block in Claude Desktop's chats and tasks on third-party providers
* Fixed `--system-prompt-file` and `--append-system-prompt-file` sending garbled text when Python or PowerShell on Windows saved the file as UTF-16 or in the system code page
* Fixed `claude mcp list` and `get` ignoring env vars set in a trusted project's settings (anthropics/claude-code#11927)
* Fixed the agents view and background sessions failing to start in a sandbox that doesn't let Claude Code read your home folder (anthropics/claude-code#103562)
* Fixed Read missing files whose names have no-break spaces, or accents or Korean letters as a Mac stores them, and macOS screenshots with a lowercase "pm", a suffix such as "(2)", or a Czech or Slovak name
* Fixed skills set to Sonnet 4.6 failing with a 429 in 1M-context sessions when usage credits are off (anthropics/claude-code#34296)
* Fixed Remote Control and headless sessions telling Claude that working claude.ai connectors need a sign-in (anthropics/claude-code#89604)
* Fixed @ file suggestions being empty in a folder that the enclosing git repository ignores, and Tab replacing a typed path with a different file, including for new and gitignored files
* Fixed Remote Control's diff leaving out new files that Claude created before a `/login`, a `/branch` or a killed process
* Fixed an AGENTS.md being sent to Claude twice when `~/.claude/CLAUDE.md` links to it
* Fixed agent files with a `description` but no `name` being skipped silently: `/status`, `/doctor` and the "agent not found" error now name the file
* Fixed Claude not being told about a language server error it had just introduced when the file already had ten or more errors above it
* Fixed `/resume <session-id>` saying that a session from another folder was not found; it now shows the command that opens it (anthropics/claude-code#120911)
* Fixed Cmd+1 approving a permission prompt in terminals that pass Cmd keys on
* Fixed charts failing on JSON records that don't all have the same fields, or that each span several lines as `jq` prints them (anthropics/claude-code#117807)
* Fixed the suggested `ant auth logout` command not ending the sign-in behind an `ANTHROPIC_BASE_URL` gateway
* Fixed chats in Claude Desktop on an organization's own model provider or server staying blank when the model's reply came back empty, and showing tables and code blocks as raw text after a long reply reached its length limit
* Fixed Claude Desktop on a third-party provider giving up after three overloaded errors on Opus
* Fixed subagents running on the session's model on Vertex AI when `availableModels` allowed the requested model by its short name
* Fixed auto mode blocking shell commands that read Claude's own skills and memory when `permissions.blockReadsOutsideWorkingDirectories` is on
* Fixed MCP prompts with a space in their name failing with "Unknown command": their commands now have underscores instead
* Fixed a plugin's question disappearing from the Claude mobile app during Remote Control when Claude's turn ended before it was answered (anthropics/claude-code#120341)
* Fixed `disable-model-invocation` being ignored when a skill or command file starts with a blank line
* Fixed Stop hooks timing out and being skipped when the computer slept while they ran
* Fixed WebFetch garbling numbers: formulas on sites like arXiv are no longer doubled or dropped, and raised cents, fractions and struck-out prices no longer run together
* Fixed `/model` saying that your pick is the default for new sessions where a settings file or `ANTHROPIC_MODEL` makes them use another model
* Fixed wrong advice about settings, hooks and keybindings from `/update-config`, `/doctor` and the keybindings skill
* Fixed times signs disappearing from sums and formulas in replies, such as `2*3*4` showing as `234`
* Linux: Fixed a memory file or folder that Claude Code opened closing when you exit Claude Code, and the browser that `/chrome` opens being closed after 10 minutes or when you exit, or reopening by itself after it crashed or was killed
* Fixed Claude still refusing a step that auto mode had blocked after you switched to bypass permissions
* Fixed sandboxed npm commands in `claude -p` waiting over a minute and then failing on an allowed registry in cloud containers
* Fixed hooks and other settings from an untracked `.claude/settings.local.json` staying off when settings reloaded while git was busy
* Fixed interactive sessions starting a second copy of an MCP server when its config uses a variable set in the project's settings `env`
* Fixed language servers using more memory with each finished worktree subagent, and reporting false errors in its files after the worktree was removed
* Fixed typing a message while Claude Code starts in a new folder: the rest of it and Return no longer answer the trust question, and the message waits in the prompt
* Fixed Tab in the `@` file list inserting part of a path instead of the highlighted row; on a folder, the list now stays open to show what is inside
* Fixed the AWS SSO token refresh for `sso_session` profiles ignoring `HTTPS_PROXY` in terminal sessions on Bedrock and Claude Platform on AWS
* Fixed a change of permission mode not being saved when you leave the conversation with `/clear` or `/resume`
* Fixed subagents being refused with "zero tools" when all their tools come from an MCP server that is still connecting
* Fixed Claude repeating an MCP tool call after a broken connection was reported as "EPROTO: The TLS handshake failed"; it is now told that the call may have run
* Fixed `--teleport` refusing to switch branches when the cloud session's latest commit wasn't pushed: it now uses an earlier pushed commit, or your local branch of that name as it is
* Fixed cloud sessions losing your answer to Claude's question when the session had restarted and you pressed Stop right after answering
* Fixed Claude continuing interrupted work by itself when you open a cloud session more than 7 days later
* Fixed edits accepted in the IDE's diff tab counting twice in OpenTelemetry (`tool_decision`) and analytics. Counts from before the update stay too high, so the drop doesn't mean people accept less
* Windows: Fixed auto mode refusing Bash commands with `cd <folder> &&` after a hook changed them or an earlier command moved the shell
* Windows: Fixed `claude plugin install` failing with EPERM or EBUSY while a virus scanner holds a downloaded file
* Fixed sandbox network prompts not appearing in teammates' tmux panes and in sessions started in a tmux that Claude opened
* Fixed Claude being given only a file's name for new editor or language server errors, so it couldn't tell files such as two `index.ts` apart
* Fixed Claude seeing only `{}` when an MCP tool returns text together with an empty `structuredContent` object
* Fixed plan mode sometimes showing an earlier plan for approval when planning again in a resumed or forked session, on Bedrock, Vertex and Foundry
* Fixed Claude staying stopped after an auto mode outage when a finished background task, a scheduled task or another session woke it
* Fixed a queued message or a background task's report restarting work you had stopped in a scheduled task, with telemetry off or on self-hosted runners that use a cloud provider
* Fixed typed @-mentions attaching the wrong file or MCP resource, or none, when the name ends in a non-English letter, such as `@café` or `@docs/設計`
* Fixed a script's `mv` failing in WSL, on a network share mounted by name (`\\server\share`), while Claude Code was reading the repository for a file diff
* Fixed a plugin's packages not installing when its `package-lock.json` names a single `os`, `cpu` or `libc`, as `sass-embedded` does; run `claude plugin update` to get them
* Fixed scheduled jobs failing when Claude asked for one that survives restarts in a session that can't save it; the job now runs for the session
* Fixed failed web fetches showing a byte count, raw error data or only "Failed": the row now gives the reason, such as the site refusing the visit
* Fixed Claude in `-p` and cloud sessions losing what an async `SessionStart` hook told it when the session's first message is edited, retried or rewound
* Fixed background sessions losing an open sandbox prompt without a word when they end while idle
* Fixed removed turns returning on resume after replacing the first prompt through `/rewind` or Esc, when a `SessionStart` hook printed nothing or a usage credits notice was shown
* Fixed Claude repeating tool calls when a `PreToolUse` hook deferred several calls of one response and the app sent their results itself
* Fixed Claude not reading the result of a deferred tool call that an Agent SDK app sends with a resume
* Fixed Bash commands with a heredoc or `<` hanging until their timeout on a stray `cat` that had nothing to read
* Fixed replies between sessions on the same computer getting lost when the other session had restarted
* Fixed a message to another session on the same computer sometimes still going out after you pressed Esc
* Fixed Claude sometimes reading a queued message twice when Stop or Send now interrupted its work
* Fixed messages queued in the terminal waiting until the turn ends after you approve a plan or change the permission mode, when a `UserPromptSubmit` hook is set
* Fixed vim mode's i, a and . typing inside a pasted-text placeholder, which dropped the paste on submit
* Fixed the usage-limit menu opening when only a background agent had hit the limit, which held back queued work after the reset
* Fixed voice dictation losing the last words when a line break or space was typed while it was transcribing, or when Enter was pressed right after speaking in `claude agents`
* Windows: Fixed hooks and skill commands that are `.sh` files opening in a separate window when they run in PowerShell; Claude Code now says how to run them (anthropics/claude-code#63641)
* Fixed pressing Stop (or Esc) right after sending a second message being ignored while Claude Code waited for a sign-in or `apiKeyHelper`
* Windows: Fixed blank terminal windows opening in Claude Desktop when a Bedrock session's AWS profile uses `credential_process`
* Fixed a tool call from a flagged response starting while the question about switching models was open
* Fixed scheduled tasks in the Claude desktop app waiting on the one-time question about switching models
* Fixed `--teleport` refusing a cloud session's new branch when its latest commit came from a cherry-pick, revert, merge or rebase
* Fixed first-run setup in a terminal exiting when `platform.claude.com` can't be reached, though you've set `CLAUDE_CODE_OAUTH_TOKEN`
* Fixed Remote Control messages waiting behind a panel such as `/usage` or `/mcp` left open in the terminal; one now closes it once the terminal was unused for a while and has no unsent text
* Fixed newly built artifact forms losing what a viewer had typed when someone else changed the page
* Fixed Ctrl+C ending programs such as `ssh` in an attached background shell command, and Ctrl+C and Ctrl+D not working there in tmux and terminals with the kitty keyboard protocol
* Fixed sandboxed commands on Linux sometimes failing with "bwrap: Can't open source" while another subagent's worktree was being removed
* Fixed sandboxed commands failing on macOS when a path rule has a character set that ends in a dash, such as `[a-z0-9_-]`
* Fixed `ps`, `script` and `pkill` failing in sandboxed commands on a Mac when the sandbox hides a login variable or a file
* Fixed `/compact` writing a new summary instead of using the one already written in the background when a `PreCompact` hook prints instructions (anthropics/claude-code#122004)
* Fixed messages typed during a long command waiting until it ended, in the desktop app's Code tab on a third-party provider, when a hook or plugin that runs after tools was set up
* Fixed Agent SDK `sessionStore` missing the transcript entries that a full local disk refused
* Fixed `permission_denials` leaving out tool calls that were denied in background subagents, in `-p` JSON output and in streaming SDK sessions
* Fixed a mod in managed `prependPlugins` or `appendPlugins` not loading when npm or bun couldn't install its packages; the install is tried again at the next start
* Fixed `/plugin` not offering your organization's plugin marketplaces that are held at a commit
* Fixed path-scoped rules in an `--add-dir` folder never loading when `CLAUDE_CODE_ADDITIONAL_DIRECTORIES_CLAUDE_MD` is set (anthropics/claude-code#106095)
* Fixed Claude being offered the `answers` and `annotations` fields of `AskUserQuestion`, whose text was dropped without an error (anthropics/claude-code#108868)
* Fixed a claude.ai skill being moved to `~/.claude/skills/.trash` and downloaded again each time you switched between the CLI, an IDE and SDK apps (anthropics/claude-code#115048)
* Fixed Haiku 5.5 sometimes using an earlier day's date in a session that was left open overnight or resumed on a later day
* Fixed `/plan` not starting plan mode right away when Claude had yet to read your last message
* Fixed Remote Control showing a terminal session as idle, with no Stop button, while it waited on slow hooks or ran a forked skill
* Fixed agent view showing your own reply under Needs input, as failed, or as still working after you answered a background session or pressed Esc
* Fixed focus view (`/focus`) hiding Claude's answer when a `/goal` check-in on background work followed it, and dropping plans once you approve or decline them (anthropics/claude-code#121580, anthropics/claude-code#119416)
* Windows: Fixed non-English text and emoji arriving garbled when Claude sent them with `curl` in Git Bash (anthropics/claude-code#31295)
* Fixed rules with a `paths` field not loading after you allow external imports, if `.claude/rules` imports or symlinks them from outside the working directory
* Fixed shell output being erased when printing the transcript from fullscreen mode after a resize, Ctrl+L or Ctrl+G
* Fixed a long freeze at start-up when sandbox deny rules named many ports
* Fixed background commands no longer being stopped at 5GB of output after `claude respawn` or `/background`
* Fixed `claude --bg`, `claude attach` and `/background` not saying how to recover when the background service has stopped responding
* Fixed the down arrow in `/resume` jumping back to the top before older sessions were loaded (anthropics/claude-code#103881)
* Fixed Option+Delete (forward delete) clearing the rest of the line and Ctrl+Delete removing one character in the prompt: both now delete the next word (anthropics/claude-code#113027)
* Fixed focus view (`/focus`) hiding Claude's answer when a Stop hook sent it back to work, and hiding Claude's explanation while a question it asks is open (anthropics/claude-code#121028)
* Fixed branches with `#` or non-ASCII letters in their name being read as `HEAD`, which hid their pull request from the footer and their commits from Remote Control's diff
* Fixed a wrong `ANTHROPIC_BASE_URL` being reported only as a problem with the selected model; the error now also says to check the address
* Windows: Fixed a used stashed prompt or a stopped `/loop` coming back in a background session when antivirus briefly held its file
* Windows: Fixed Grep and Glob returning files from old plugin versions when searching from the root of a local drive or a `\\server\share` path
* Fixed subagents not being told at the start that an MCP server defined in their agent file failed to connect
* Fixed the Claude apps gateway wrongly warning at startup (since 2.1.354) that later releases may not connect to some of your servers and databases; their TLS settings don't need to change
* Fixed a full-width space after `description:` dropping a skill's, command's or agent's whole frontmatter
* Fixed Claude not noticing commits made on branches with non-English names, such as `修复登录`
* Fixed Team and Enterprise admins missing the "now using usage credits" notice when it appeared behind a permission prompt
* Fixed mouse selection in fullscreen copying tabs as spaces, which broke pasted tables and Makefiles
* Fixed links in tool output including the bracket, comma or full stop after the address, which opened the wrong page
* Fixed the `@` file list missing names with accents, or with letters such as ł and ø, when you type plain letters (`@resume` now finds `résumé.md`)
* Fixed Claude being told after a resume that a finished background agent didn't finish
* Fixed sandboxed npm commands being reported as blocked, or asking about registry.npmjs.org, when only npm's check for a newer npm was refused
* Fixed the changes list in Remote Control sessions hiding uncommitted edits behind commits, and missing committed work, when no Git remote is named origin
* Fixed Remote Control permission alerts not reaching your phone when the app running Claude Code, such as Claude Desktop, had just answered another permission request by itself
* Fixed startup, `/model`, subagents and skills calling `sonnet` or `opus` restricted when your organization allows an older version of it: they now say which version runs
* Fixed the Team and Enterprise startup error blaming Anthropic when a proxy redirects the request: it now names the host that IT has to allow
* Fixed WebFetch garbling pages that declare an encoding other than UTF-8, such as Shift_JIS, GBK or windows-1251
* Fixed a `skill.md` in `.claude/commands` silently hiding other commands: they now load, or a warning names them
* Windows: Fixed Claude trying PowerShell first in non-interactive runs that allow only Bash
* Fixed Claude apps gateway sign-in failing with "Failed to persist gateway TLS pin" on Macs where the keychain takes more than 2 seconds to respond
* Fixed `claude agents` showing a background session that a crash or restart cut off as if it had completed or was still running: its row now says "Cut off"
* Fixed a container's session disappearing from `claude agents`, messaging and resume checks when another container sharing its config folder started a session with the same process ID
* Fixed sessions that run as a container's main process not showing in `claude agents` or being found by resume checks
* Fixed `--permission-prompt-tool` rejecting answers with null optional fields, or sent both as text and as matching `structuredContent` as FastMCP sends it; an allow with `"updatedInput": null` now runs the original input
* Fixed auto mode refusing messages to other agents after a hook changed the message or an earlier tool call in the same response
* Fixed sign-in failing for an MCP server with headers that was added with `claude mcp add-json --client-secret`; remove an affected server and add it again
* Fixed an MCP server's `headersHelper` failing silently: `claude mcp list`, `claude mcp get` and `/mcp` now say when it failed or gave no usable headers
* Fixed Backspace deleting a whole syllable instead of its last sign in Thai, Hindi, Bengali, Khmer and related scripts (anthropics/claude-code#83449)
* Fixed `/code-review` with a pull request number sometimes reviewing nothing on a clean, pushed branch when the pull request couldn't be read
* Fixed the prompt for a path in `sandbox.filesystem.ask` not appearing while a background command keeps running
* Fixed subagents on direct connections sometimes paying to cache the conversation twice after a long pause
* Fixed `@` suggesting no files from a repository cloned inside your project, except in Windows terminals (anthropics/claude-code#15192)
* Fixed a failed MCP tool call's error also showing the tool's input schema and instructions meant for Claude
* Fixed Remote Control's diff leaving out a file that Claude created when the repository has many other untracked files
* Fixed the cursor, clicks and selections landing on the wrong letters in Hebrew, Arabic and Persian prompts, in Windows terminals and VS Code's terminal
* Fixed `git stash -u` and `git clean -fd` failing on `.claude/.cc-writes` with the sandbox on, in a repository that Claude created in the same session
* Fixed cloud sessions with the sandbox turned on offering "Always allow" for a blocked site, which the next session didn't remember
* Fixed cloud sessions with the sandbox turned on ignoring a yes to a blocked site when it came after the session had gone to sleep
* Fixed a web filter's 404 page being shown as a problem with the selected model, and its 418 as a bare status: the error now says that a filter, VPN, or firewall may be the cause
* Fixed web searches limited to certain sites failing when one of them can't be searched; the others are now searched (except in some cloud sessions)
* Fixed picking a file from the `@` list deleting the rest of the prompt when the cursor was just past a closing quote
* Fixed the "No suitable shell found" error giving advice that didn't work: it now says to install bash or zsh, or to set `CLAUDE_CODE_SHELL`, and then restart
* Fixed a fast `apiKeyHelper` occasionally failing with "did not return a value" on a busy Mac
* Fixed Claude not being told about a Stop that came just after a message had interrupted the turn, or while a finished turn's summary was being written, in SDK, Desktop and cloud sessions
* Fixed `/compact` pointing Claude at a missing transcript after `claude purge`
* Fixed a background MCP task's form staying open, and holding back the task's result, after its question was answered elsewhere
* Fixed Claude saying that a session was stuck after auto mode could not evaluate a single action
* Fixed the permission prompt for approving or rejecting a teammate's plan showing JSON instead of words
* Fixed older files dropping off the Outputs list in long cloud and Remote Control sessions that run with telemetry turned off
* Fixed Claude sending people to the Claude desktop app, instead of their terminal app, to grant computer use's macOS permissions
* Fixed `claude auth login` and `claude setup-token` sometimes failing with HTTP 429 when run inside a Claude Desktop session that uses a third-party provider
* Fixed `/diff` saying "No changes yet" when it couldn't read the changes, in cloud sessions or with the diff plugin turned off
* Windows: Fixed simple `cmd /c` hooks, such as `cmd /c npm test`, not running their command in Git Bash
* Windows: Fixed some PowerShell 5.1 commands that contain a relative path being refused
* Linux: Fixed sessions hanging after a few prompts when another user's program was stuck on an unresponsive network mount
* Fixed a per-model `maxEffortLevel` being ignored on Amazon Bedrock when saved under an application inference profile's ARN or an alias pinned to it
* Fixed token counting requests on Amazon Bedrock not sending the routing headers from `ANTHROPIC_CUSTOM_HEADERS` or `customHeadersHelper`
* Fixed cloud sessions returning to the previous model after a restart when the new model was picked at a usage limit
* Fixed resuming a session that stopped during its first tool call giving Claude a different set of tools
* Fixed Claude being told that the user refused a tool call when Claude or the system stopped an agent, on Bedrock and Vertex and with telemetry off
* Fixed Claude in cloud sessions describing placeholder credentials, such as in `AWS_ACCESS_KEY_ID` or `GH_TOKEN`, as real ones
* Fixed `skipWebFetchPreflight` in a computer's managed settings no longer applying after an Enterprise Admin Console sign-in
* Fixed Remote Control showing `/rc active` while the connection was down; it now shows `/rc reconnecting` when the connection stays down
* Fixed tables with Hebrew or Arabic swapping their columns inside code blocks and quotes, mixing up words in wrapped cells, and ignoring column alignment, on Windows and in VS Code's terminal
* Fixed `/ide` mistaking unrelated processes for VS Code on Linux, and not finding editors running in WSL
* Fixed removing a sandbox credential mask not taking effect until restart
* Fixed Claude misreading names and addresses in non-Latin alphabets when a fetched JSON page sent them as `\uXXXX` escapes
* Fixed split-pane (tmux and iTerm2) teammates ignoring the effort level set in their agent file (anthropics/claude-code#80569)
* Fixed `/model` offering only an older Fable version instead of the current one when feature flags don't load, such as with telemetry off
* Fixed the error saying "Connection refused" when the API server or gateway didn't answer in time (anthropics/claude-code#121469)
* Fixed `DISABLE_PROMPT_CACHING_MYTHOS` and `DISABLE_PROMPT_CACHING_FABLE` being ignored for a Bedrock inference profile ARN
* Fixed the LSP tool leaving out results from a git repository inside a folder that an outer repository ignores, and in source-generated code when a `.gitignore` rule such as `bin/` matches part of their address (anthropics/claude-code#118076, anthropics/claude-code#98831)
* Fixed `make` and `diff` failing with "function definition file not found" in the Bash tool when zsh uses Prezto
* Fixed Claude not being told how a background command ended when it tried to stop one that had just finished (anthropics/claude-code#115033)
* Fixed `claude --bg --resume <session-id>` reporting success when no conversation has that ID; it now says so and exits with an error (anthropics/claude-code#113867)
* Fixed `claude logs` showing Claude's suggested reply as if you had typed it when nobody has the background session open (anthropics/claude-code#112573)
* Fixed `claude plugin update` failing with "Path traversal detected" for a marketplace at the root of a drive or network share, and replacing an unchanged plugin that has no version when its repository is on a branch with `#` or non-ASCII letters in its name
* Fixed `claude plugin eval` writing each run into or next to a case's `context.history_file`, which could let later runs see earlier runs' answers (anthropics/claude-code#107478)
* Fixed `/permissions` saying that an auto mode rule was added in a session started with `--restricted`, or with `--setting-sources` without `user`, where the rule never applied
* Fixed sessions linking another pull request than the one Claude opened when the same command printed another address after `gh pr create`
* Fixed Send now starting the next tool call before Claude reads your message in Claude Desktop's chats on an organization's own server
* Fixed pictures and PDFs sometimes turning into Google Docs when Claude saves them to Google Drive
* Fixed Claude taking `ys` as a yes in Ukrainian conversations, where it is often "ні" (no) typed with the English keyboard layout
* Fixed GitHub showing an error page after `/bug` when the report was long or not in English
* Fixed Hebrew, Arabic, Persian and Urdu words showing backwards in VS Code's terminal after `/terminal-setup`, and long Arabic, Persian and Urdu replies losing the first words of a line there on Windows
* Fixed Japanese and Chinese answers leaving rows half empty (anthropics/claude-code#104606)
* Windows: Fixed git fetches waiting on a hidden SSH prompt when `core.sshCommand` or `GIT_SSH_COMMAND` names a path with an escaped space
* Fixed compaction freezing after thousands of consecutive failed turns
* Fixed `/rewind` changing file permissions when `~/.claude` is on an SMB or FAT drive
* Fixed the Changes pane of running cloud and Remote Control sessions listing files that Claude had deleted or undone
* Fixed rules not loading when their `paths` were joined by a full-width comma, such as `src/**，docs/**`
* Fixed `UserPromptExpansion`, `SubagentStart` and `SubagentStop` hooks never running when their matcher listed a name with accented or non-English letters, such as `deploy, reversión`
* Fixed `/goal` taking a non-English word for cancel, such as `/goal 취소` or `/goal cancelar`, for a new goal
* Fixed Windows paths in slash command arguments losing their backslashes before non-English folder names
* Fixed a commit message, comment or search that only mentions `gh pr create` being recorded as a created pull request when another command runs beside it
* Fixed `claude -p "/autocompact"` and `claude -p "/context"` reporting a 1M auto-compact window when it's really 400K (anthropics/claude-code#120258)
* Fixed `/usage` showing the wrong reset date for the monthly spend limit outside UTC; it now shows the exact time in your time zone
* Fixed an older clipboard image being attached when a dragged macOS screenshot couldn't be read
* Fixed text copied from Claude Code on Windows pasting as nothing across Remote Desktop (anthropics/claude-code#119805)
* Fixed dragging over blank rows in fullscreen replacing the clipboard with empty lines
* Fixed the mouse wheel replacing your prompt with earlier ones in fullscreen with `CLAUDE_CODE_DISABLE_MOUSE` set, in GNOME Terminal and Ghostty
* Fixed Tab not completing program names in shell mode (`!`) (anthropics/claude-code#15848)
* Fixed path completion for `/cd`, `/add-dir` and `@` paths leaving out symbolic links to folders or listing them as files (anthropics/claude-code#120046)
* Fixed sessions sometimes showing as needing input right after you answered or skipped Claude's question
* Fixed `InstructionsLoaded` hooks running twice for each file when a `-p`, SDK or cloud session starts with `--resume` or `--continue`; they now run at the first load after the resume
* Fixed `claude plugin marketplace update` and `claude plugin update` failing for GitHub marketplaces whose repository uses SHA-256 (anthropics/claude-code#117873)
* Fixed Read failing on PDF page ranges and long PDFs when `pdftoppm` can write PNG but not JPEG
* Fixed Emacs crashing when Claude Code starts in some versions of its vterm terminal
* Fixed copying text printing `52;c;` and base64 over the prompt in Vim's or Neovim's `:terminal` inside tmux (anthropics/claude-code#109200)
* Fixed entering an existing worktree sometimes failing with "failed to read …/commondir" while another worktree was being added or removed
* Fixed not being able to approve a saved workflow that has an `allow` rule when there is also an `ask` rule for `Workflow`
* Fixed auto mode denying a parallel tool call after a PreToolUse hook changed a call's input, if an earlier call's hook was still running
* Fixed a subagent's view in auto mode showing prompts from the main conversation as if you had sent them to the subagent
* Fixed Claude missing the result of a quick MCP tool call that had just begun when you sent a message with Send now
* Fixed tool calls missing from the transcript when their arguments weren't valid, or when a shell, file or search tool isn't available on this computer
* Fixed scheduled tasks that start with a slash command using the wrong date, or not knowing that they run late
* Fixed a message sent right after a reply waiting a few seconds in sessions that `claude remote-control` started
* Fixed self-hosted runner sessions overriding a `--max-old-space-size` already set in `NODE_OPTIONS` with an 8 GiB limit; the size you set now applies, even a smaller one
* Fixed WebFetch reporting a host as refused when a network proxy answered the domain safety check with a JSON error of its own
* Fixed files of plugins removed on claude.ai staying on disk when `CLAUDE_CODE_DISABLE_NONESSENTIAL_TRAFFIC` is set
* Fixed Claude often not seeing dark text in large images with a transparent background
* Fixed Claude treating a web fetch, search or file read as refused when sending a message with Ctrl+Enter interrupted it before it started
* Fixed `claude -p` not saying when it switched to the model set with `--fallback-model` or `fallbackModel`
* Fixed saved scheduled tasks that can't run in a session, such as in safe mode, counting toward its limit of 50
* Fixed Remote Control's diff missing changes in a repository created with `git init` during the session
* Fixed some cases of `umount` and `hdiutil detach` failing as busy while Claude Code was reading the repository for a file diff
* Fixed SendMessage reporting a failure when a message to a stalled session on the same computer timed out but could still arrive
* Fixed SendMessage wrongly reporting a running session on the same computer as gone when it refused the message
* Fixed `claude plugin validate` passing agents in `.claude/agents` that don't load because they have no description
* Fixed `/code-review` skipping rules in files and folders with non-English names, such as `@コーディング規約.md` in `REVIEW.md`
* Fixed Hebrew, Arabic and Persian text being copied backwards in fullscreen mode, and not highlighted by transcript search, in Windows terminals and VS Code's terminal
* Fixed table values showing under the wrong heading, and names such as `.env` showing as `env.`, in Hebrew, Arabic and Persian text on Windows and in VS Code's terminal
* Fixed brackets, `<` and `>` being drawn backwards in Hebrew, Arabic and Persian sentences on Windows, in WSL under Windows Terminal and in VS Code's terminal
* Fixed Remote Control showing no warning when a PreToolUse hook crashed, timed out or couldn't start
* Fixed new sessions in the desktop app's Code tab not applying a project's settings that turn off artifacts
* Fixed `claude -p` not warning that a model is retiring when `availableModels` or `deniedModels` restricts an alias such as `opus` to that version
* Fixed the `/copy` picker leaving out code blocks inside lists, and a message typed over the picker choosing a row instead of going to the prompt; a reply whose code is all in lists is still copied whole with no picker
* Fixed WebFetch's failed domain safety check error naming claude.ai instead of api.anthropic.com, and added what failed to it (an HTTP status, an error code, a timeout or a proxy's refusal)
* Fixed Claude apps gateway token counts failing on Amazon Bedrock when `AWS_USE_FIPS_ENDPOINT` or `AWS_USE_DUALSTACK_ENDPOINT` is on
* Fixed `claude agents --json` showing a background session with an open sandbox prompt as idle
* Fixed sandboxed commands on macOS exiting with "sandbox proxy: bad host" when they source the output of `env`
* Fixed Claude sometimes saying, after a conversation was compacted, that a command had run twice when it ran once
* Windows: Fixed very long plain-ASCII Bash commands being refused when `LANG` isn't UTF-8
* Fixed `claude -p` with `MCP_CONNECTION_NONBLOCKING=0` giving up on a slow claude.ai connector list after 10 seconds despite a longer `MCP_CONNECT_TIMEOUT_MS`
* Fixed Claude asking again to read another organization's artifact after you allowed it in a cloud session that had paused
* Fixed new Claude Desktop Code sessions showing Fast mode on during a first turn that ran at standard speed, for people without usage credits
* Fixed the spinner turning red, as if Claude had stalled, while a long hook runs
* Fixed `aN;NaNm` being typed into the prompt in fullscreen mode after scrolling on a touch screen, or clicking a file link, in some VS Code-based terminals (anthropics/claude-code#76083)
* Fixed inaccurate descriptions of settings, hooks, plugins and self-hosted runner flags in `--help`, editor hints and the claude-code-guide agent
* Fixed `claude plugin uninstall` suggesting `--scope managed`, which it refuses, for a plugin your organization manages, and `/plugin` and `claude plugin enable` saying "to disable it" when they refuse to enable or uninstall a plugin installed at managed scope
* Fixed `/model`, `/status` and `/config` showing a fixed model instead of Default after resuming a conversation
* Fixed Agent SDK `sessionStore` losing a started command or a switch to a worktree when the local disk was full
* Fixed `claude mcp serve` refusing skills from a repository you trusted when the server starts in a folder above it
* Fixed `/remote-control`, `/schedule`, `/teleport`, `/ultrareview` and `/autofix-pr` pointing to Claude for Enterprise when `ANTHROPIC_API_KEY` overrides a claude.ai login
* Fixed images sent from a phone or the web over Remote Control while Claude is working not appearing in the terminal transcript
* Fixed charts merging Google Cloud Monitoring resources into one line, reading 12.500 as 12.5 in semicolon-separated tables, and not noting averaged Datadog points
* Fixed `/export`, `/plan` and `/context` reversing Hebrew, Arabic and Persian text on Windows and in VS Code's terminal
* Fixed `--json-schema` returning no structured output when the right `enum` choice had a no-break space or a separately stored accent, as macOS file names often do
* Fixed `claude plugin eval` running and scoring cases without the plugin when a plugin it depends on isn't loaded; the case now stops and says which one is missing
* Fixed `claude plugin install` reporting plugin options that have a default as not yet set (anthropics/claude-code#119093)
* Fixed later edits of a settings file not counting in a running session after a folder had briefly taken the file's place
* Fixed incomplete JSON in `--settings` being reported as a missing settings file
* Fixed a file in `managed-settings.d` losing its rules silently when it couldn't be read at startup and was then removed
* Fixed `claude mcp serve` not saying when a settings file couldn't be read
* Fixed workflows failing at start when their session's `subagents` folder is a link to another disk
* Fixed skills being listed twice when a plugin bundles them and its own MCP server also serves them (anthropics/claude-code#112932)
* Fixed `/btw` and mid-task quick replies treating a hidden "don't use the advisor" note as something you typed (anthropics/claude-code#93673)
* Fixed the footer in background sessions staying on the first PR the session opened, even after it was merged or you switched branches (anthropics/claude-code#100360)
* Fixed a false GitHub rate limit warning when `gh` output, such as an issue or pull request, only quotes the rate limit error
* Fixed `/design-sync` previews taking seconds each with large icon libraries, and failing to build when an npm package's `browser` field turns a file off (anthropics/claude-code#103453, anthropics/claude-code#97071)
* Fixed Claude's status (working, waiting, done) never showing in some terminals, such as iTerm2 with tmux integration (anthropics/claude-code#105534)
* Fixed copying in fullscreen mode: triple-click copying one word instead of the line on GNOME with Wayland, and a quick mouse drag leaving out the end of the copied text (anthropics/claude-code#121070)
* Fixed a git process that could stay running on macOS after Claude Code ended (anthropics/claude-code#121962)
* Fixed your HTTP hooks failing to reach their server after Claude enters a worktree, when only the project's settings turned the sandbox on
* Fixed `claude plugin validate` stalling on Linux when `/home` is an autofs mount, reporting false type errors in a plugin's own Bun, Node or Vitest tests when the plugin has a hooks module, and passing a plugin whose skill folders share one name, such as `总结` and `新闻`, although Claude sees only one of them
* Fixed open sessions not saying that `/reload-plugins` is needed when a plugin is installed again at the same version and its hooks stop
* Fixed `cp` and `sed` asking for permission to edit a plugin's file that they only read, when the command uses a variable or a wrapper and your account can't change the file
* Fixed a note typed with Yes at a permission prompt not reaching an agent teammate in its own pane
* Fixed Ctrl+Enter (send now) not working after attaching to a running session from a remote client, such as VS Code Remote Tunnels (anthropics/claude-code#104265)
* Fixed Shift+PageUp and Shift+PageDown moving the cursor in the prompt in terminals that send these keys to Claude Code
* Fixed Ctrl+G hiding the conversation while Zed, Neovide or an Emacs client window is open
* Fixed `/code-review` saying "Unrecognized flag" when a note in Chinese, Japanese, Thai or Hindi mentions a flag such as `--dry-run`, and `/code-review ultra` saying nothing about a mistyped flag like `--fixx`: it now names the flag before the cloud review starts
* Fixed Claude being told that you edited a plan that you approved unchanged, in sessions on an organization's own server
* Fixed subagents in headless sessions being told that the agents they start run in the background
* Fixed `asyncRewake` hooks being stopped at their timeout without any message
* Fixed words in angle brackets, such as `<div>` or `Promise<void>`, disappearing from questions and results in agent view
* Windows: Fixed `claude plugin eval --scaffold` running `scaffold_script` in WSL's bash, not Git Bash, and failing (anthropics/claude-code#118392, anthropics/claude-code#117990)
* Windows: Fixed language servers installed with npm failing to start when the user name or folder contains a full-width space
* Fixed a scheduled task's run staying in the Remote Control session list for weeks if the computer shut down before the run's session ended
* Fixed `claude --remote-control` without a terminal failing with an error about `--print`: it now says that it needs a terminal and points to `claude remote-control` (anthropics/claude-code#77751)
* Fixed `/schedule` setting one-time tasks an hour off in British Columbia, Alberta, Manitoba, the Northwest Territories and Morocco, which stopped changing their clocks in 2026
* Fixed `/usage` and `/doctor` naming no file and offering no fix when your home folder's name has a space or a non-English letter
* Fixed `/insights` showing "No data" when its requests to the model failed: the report and the chat now say what is missing and why (anthropics/claude-code#106024)
* Fixed `/code-review --stack` telling you to restack and fetch when the session hadn't started in the repository (anthropics/claude-code#120363)
* Fixed accented letters pasting the clipboard in Terminal.app when "Escape non-ASCII input with Control-V" is on
* Fixed links in replies taking in Chinese or Japanese punctuation and the text after it
* Fixed long web addresses in code blocks opening only the part on the clicked row
* Fixed Ctrl+W deleting a whole Japanese, Chinese or Thai sentence instead of one word
* Fixed the cursor jumping to the start of your draft after pressing Up and then Down through prompt history
* Fixed letters landing in the wrong place after pressing the left arrow in the `ctrl+r` history search
* Windows: Fixed garbled output from commands such as `wsl --list` and `wsl --status`
* Fixed cloud sessions waiting for a site to open after one device allowed it and another then denied it
* Fixed `CLAUDE_CODE_DISABLE_EXPERIMENTAL_BETAS`, a setting for gateways, turning off tool search in the desktop app's Code tab when telemetry is off
* Fixed Claude cropping phone photos in the wrong place when the file is stored rotated
* Fixed an old prompt suggestion, including a plugin's, staying in the prompt after a background task's turn or after clearing the conversation with a keybinding
* Fixed a permission prompt not being read in screen reader mode after you send or clear a half-typed message
* Fixed copying a long draft in fullscreen mode adding a line break wherever the text wrapped
* Fixed an agent's tool call showing as failed in auto mode when it was only skipped so the agent could read a message first
* Fixed a stopped background MCP task giving no warning when its server didn't confirm the stop and might still be running it
* Fixed selected lines you had removed from the terminal prompt coming back after a VS Code window reload or extension restart
* Fixed Claude saying in cloud sessions that a finished background agent was still running after you edited or retried a message
* Fixed Claude not saying that a repeating job it schedules in a cloud session stops soon after the session goes idle
* Fixed `/design-sync` leaving event props such as `onCheckedChange` and some theme colors out of the design system
* Fixed Remote Control blaming your organization's policy when your own settings turned it off; it now names the settings that set `disableRemoteControl`
* Fixed Remote Control not telling people on phones and claude.ai when to write again after a usage limit
* Fixed `claude remote-control` showing no activity for its sessions in its terminal
* Fixed a Remote Control session whose picked subfolder is gone still showing as connected on claude.ai
* Fixed OpenTelemetry cost and token metrics missing `skill.name` after a subagent that no skill started loads a skill
* Fixed `CLAUDE_CODE_RETRY_WATCHDOG` sessions waiting too long to retry after the computer was suspended
* Windows: Fixed subagent transcripts being left behind when entering or leaving a worktree, or running `/cd`, while another program has one of them open
* Fixed `file_exists` graders in `claude plugin eval` never matching a path that starts with `./`
* Fixed the list of requests that the sandbox blocked pushing messages out of sight in the transcript view
* Fixed some refusals of a `/plugin` command from a `claude-cli://` link telling you to retype it in the same session, where it was refused again
* Fixed `/effort status` and `/model status` naming a level above the effort cap
* Fixed a rare failure to resume a session in a worktree that has an invalid settings file
* Fixed the built-in chart tool being missing from a session's first request when tool search is off, which wrote the prompt cache twice
* Fixed the built-in `gh api` in cloud sessions suggesting a `GH_REPO` fix that fails when the variable comes from settings
* Fixed `claude remote-control` asking for a login when a cloud provider, gateway or custom base URL is what keeps it off
* Fixed `/focus` leaving the screen, Claude and Remote Control clients in different views with a `viewMode` setting, `--verbose` or the classic renderer
* Fixed the changed files sidebar opening by itself in background sessions when `tui` is set to `default`. `/diff` still opens it
* Fixed images staying blank for the whole session inside tmux when tmux took more than a second to answer at startup (anthropics/claude-code#108514)
* Fixed the chat jumping to the bottom after Ctrl+Z and `fg` in fullscreen mode when you had scrolled up, and ctrl+o in fullscreen showing the compact summary between a question and its answer (anthropics/claude-code#121584, anthropics/claude-code#95709)
* Fixed dragging to select text in VS Code's terminal doing nothing after the mouse rested for 5 seconds, in fullscreen mode
* Fixed a line typed right under a list being indented under the last item once the message was sent (anthropics/claude-code#118338)
* Fixed issue references such as `owner/repo#N` linking to github.com in subgroup projects on a self-hosted GitLab server
* Fixed bold text such as `**<5ms**` showing its asterisks when a `>` came later in the paragraph
* Fixed focus view's summary not showing the lines removed when Claude overwrites a file
* Fixed chart axes and labels being invisible in terminals whose bright black matches the background, such as Solarized Dark (anthropics/claude-code#120672)
* Fixed comments and decorators being invisible in diffs and file previews on Solarized Dark with the `dark-ansi` theme
* Fixed fullscreen mode display issues: a long URL in a table pushing the columns after it off screen, and link tooltips repeating a web address that is already visible and covering the line above (anthropics/claude-code#120207)
* Fixed a line of Claude's reply disappearing from a narrow terminal when a dynamic workflow finished
* Fixed a two-second delay at exit when the program reading Claude Code's output had already closed
* Fixed Claude getting an error instead of the output when a Bash or PowerShell command prints only the data URI of an SVG or a cut-off PNG
* Fixed a hang when a `footerLinksRegexes` pattern or hook matcher took very long on text it doesn't match
* Fixed FileChanged hooks sometimes running for unchanged files when a session starts in a project on a network drive
* Fixed `/workflows` showing 0 tokens for an agent in Code Mode after each script that calls a tool, and for running agents behind gateways that report usage only at the end of a reply
* Fixed `InstructionsLoaded` hooks missing `agent_type`, or not running from the agent's own file, when a `-p` session starts with an agent
* Fixed the reason being cut off when a `UserPromptSubmit` hook blocks a prompt sent while Claude is working
* Fixed `/usage` missing the session's cost, time and subagent tokens when a terminal, Desktop or VS Code session is viewed over Remote Control on the web or in Desktop
* Fixed renaming Remote Control sessions: `/rename` not saying so when the new name isn't sent to claude.ai and phones, and a renamed session sometimes keeping its old name on claude.ai and in the apps while several Claude Code sessions are open
* Fixed Claude checking the hourly quota when a `gh` command reports GitHub's secondary rate limit
* Fixed `/branch` saying to send a message first when transcript saving is off
* Fixed `$.model.complete` and `$.model.stream` in Mods with `from` missing the prompt cache while a tool call is running (anthropics/claude-code#119547)
* Fixed a crash at startup on Linux after the binary's run path was changed with `patchelf --set-rpath`
* Fixed `/desktop` blaming the sign-in, or reading as unknown, on Linux over SSH, in Docker or WSL, or with no display
* Fixed Claude apps gateway sign-in saying to confirm the code after signing in, when the gateway asks for it first
* Fixed invisible labels in artifacts' Mermaid diagrams that have a class named `root`; pages already published need republishing
* Fixed your prompt showing twice in fullscreen mode after you scroll up and close a group of commands (anthropics/claude-code#122206)
* Fixed Down doing nothing on the last row of a prompt when there is no newer prompt to show; it moves the cursor to the end of the text again
* Fixed `claude plugin validate` skipping the type check, and `--strict` failing, for a plugin that contains a copy of Claude Code's own types file
* Fixed a session sent to the background right after an interrupt being named "\[Request interrupted by user]" instead of after your prompt (anthropics/claude-code#84789)
* Fixed the status line's `context_window` reading 0 after a reply was cut off before the server reported its usage
* Fixed the list of files edited by a Bash command including unchanged Git LFS files (anthropics/claude-code#120889)
* Fixed the prompt flashing the built-in edit before a mod's `prompt.edit` rewrite, and undo, Ctrl+Y and pasted images following that discarded edit (anthropics/claude-code#99863)
* Fixed plugins' `ui.render` hooks being told that a finished tool call was still running, which could leave its row showing as running (anthropics/claude-code#118929)
* Fixed background agents losing their task description in narrow terminal windows, where agents of the same type looked alike
* Fixed the permission mode arrows in the footer showing as empty boxes in many terminal fonts (anthropics/claude-code#85021)
* Fixed `AGENTS.md` files in subfolders not loading when Claude Code is started in the filesystem root, `/` (anthropics/claude-code#118576)
* Fixed Claude not seeing `.. warning::`, `.. note::` and `.. deprecated::` blocks in Python docstrings when it looks up a symbol with the `pyright-lsp` plugin
* Fixed the details of a background command not showing the path of its output file
* Fixed `--resume` advising `claude attach` and `claude stop` for a background session when agent view is turned off
* Fixed auto mode refusing some `rm` clean-ups that mention a folder named `cmd`
* Fixed Esc not returning a skill command to the input while one of its hooks was still running
* Fixed double-clicking the prompt's border in fullscreen replacing the clipboard with line characters (anthropics/claude-code#107375)
* Fixed hold-to-talk with a shortcut stopping and restarting while the key is held, when the system's key repeat is set slow
* Fixed the pull request badge missing from the footer when the git remote is an SSH address with a port, such as `ssh://git@ssh.github.com:443/owner/repo`
* Fixed Claude saying that a loop or reminder ends when Claude exits, in Claude Desktop's Code sessions over SSH, where it runs until you archive the session
* Fixed iOS projects in Xcode 27.2's `project.xcproj` format not being detected at session start
* Fixed Claude taking back its own answer about an image after the image was removed from the conversation
* Fixed `/btw` answering as if it were still yesterday when asked before the first message of a new day
* Fixed `/rename` with no name, and accepting a plan, naming the session in English when `language` is set to something else (anthropics/claude-code#109192)
* Fixed prompts imported from Codex with `/import` losing their first argument
* Fixed the debug log (`--debug`, `--debug-file`) losing its earlier lines without saying so when it was full and its backup file couldn't be replaced
* Fixed `/feedback` losing the GitHub issue link when no browser can open
* Fixed the workflow approval prompt showing no error when your external editor fails
* Fixed Remote Control not saying when a conversation's earlier messages aren't shown
* Fixed typed @-mentions attaching a file or folder with a similar name when the next word follows without a space, such as `@.env.例見て`
* Fixed `@` suggesting only a subfolder's files after Claude changed into it, in projects that don't use Git
* Fixed `@` suggestions cutting off the names of deeply nested folders
* Fixed the header still showing a worktree's path after the session left it, including after `/clear`
* Fixed the terminal title being left blank in tmux after leaving Claude Code: the title from before now comes back, in terminals that can restore one (anthropics/claude-code#85776)
* Fixed Python status line and file suggestion commands on Windows showing nothing when they print an emoji or a progress bar (anthropics/claude-code#120488)
* Fixed `/usage` and scheduled task times ignoring the `timeFormat` setting and 24-hour locales
* Fixed `/memory` doing nothing when "Open auto-memory folder" can't open the folder, as in WSL without `xdg-open`: it now shows the folder's path (anthropics/claude-code#81587)
* Fixed `/bug` sometimes using Claude's chat reply as the GitHub issue title
* Fixed `/export` in fullscreen leaving out the error of a failed shell command
* Fixed the reply to `/model` and `/fast` losing its note about usage credits in narrower terminals while Claude is working
* Fixed file names with non-English letters in Claude's replies not being clickable in fullscreen mode
* Fixed the `ultracode` keyword showing as a workflow request, and swallowing a Backspace, in shell mode and while viewing an agent's transcript
* Fixed JetBrains diffs always showing line 1 as changed in files that start with a byte-order mark
* Fixed `/fast` in the desktop app blaming the Agent SDK when fast mode can't be turned on, instead of giving the actual reason
* Fixed `claude plugin eval` ignoring the next flag, such as `--max-cost-usd`, after a `--model`, `--judge-model`, `--output-dir`, `--report`, `--tag` or `--allow-tools` with no value: it now exits with an error
* Fixed `claude plugin eval` saying to install a sandbox backend when a managed setting blocks Bash; the error now names the setting first and says what you can do
* Fixed the plan and workflow approval prompts ignoring a custom external editor key in `keybindings.json`, and opening the editor on Ctrl+G after it was unbound
* Fixed the session survey taking a number typed to answer Claude's numbered question as a rating, when the question arrived after the survey opened
* Fixed the `/insights` report's Copy and Copy All Checked buttons copying a literal `\n\n` instead of a blank line in suggested CLAUDE.md additions
* Fixed Claude putting an 8-character ID in front of an attached file's name in its replies in cloud and Remote Control sessions
* Fixed a stopped Remote Control server still showing as online when the first try at its deregistration fails, and its rate-limit error blaming polling at startup
* Fixed the parentheses of a tool call appearing the wrong way round around Hebrew or Arabic arguments, on Windows and in VS Code's terminal
* Fixed `/config` saving "Show tips" and "Reduce motion" for the current folder only, with no error, when the disk was full
* Fixed `claude --desktop` telling signed-out users with `forceLoginMethod` set to `console` to change the setting, when logging in to the Console works
* Fixed misleading messages for voice connection failures, `${user_config.*}` in a plugin's `headersHelper`, and `WorktreeCreate` hook folders
* Windows: Fixed a stopped background session being drawn garbled at the old size when you open it from `claude agents` after resizing Windows Terminal
* Fixed copying the `/stats` image on WSL, and on Wayland with `wl-copy`
* Fixed rejected edits sometimes showing a false "No newline at end of file" note
* Fixed `claude agents` not redrawing the screen on Ctrl+L, session rows missing a color that a plugin set with `/color` at session start, and the `ultracode` keyword not being highlighted in the input (anthropics/claude-code#117931, anthropics/claude-code#113974, anthropics/claude-code#83300)
* Fixed `/diff` showing git's header lines as changed lines when a file was replaced by a symlink (anthropics/claude-code#118572)
* Fixed a mod's `$.ui.notice` line not showing on permission prompts and the plan approval prompt (anthropics/claude-code#105448)
* Fixed older images that mods draw in the chat going blank when scrolling up in kitty and Ghostty (anthropics/claude-code#111714)
* Fixed syntax colors in the permission prompt for edits to scripts without a file extension: they showed no colors unless near the `#!` line, and some Python, Node and Ruby scripts were colored as shell scripts (anthropics/claude-code#117225)
* Fixed background sessions and their diffs staying in wrong colors in Apple Terminal after opening a stopped session or closing a second window (anthropics/claude-code#103418)
* Fixed outdated information in the `claude-code-guide` agent about `claude plugin eval`, `/skill-doctor` and setting up Claude in Slack
* Fixed the waiting time in `claude agents` starting over when a waiting session was opened or renamed (anthropics/claude-code#108535)
* Fixed an idle tab being marked as active in iTerm2 and tmux when you switch away from it
* Fixed background shell details in fullscreen losing their key hints, and the output under a long command, in a short window (anthropics/claude-code#74322)
* Fixed artifact titles and descriptions showing raw HTML such as `&eacute;` instead of the character
* Windows: Fixed the startup banner and `claude agents` cutting the project name off a long folder path
* Fixed the macOS Option-key hint suggesting `/terminal-setup` in terminals where it doesn't set that key
* Fixed Japanese, Korean and Chinese input showing in the corner of the window while renaming a session in `claude agents`
* Fixed sender names in Hindi, Thai and other languages losing their vowel signs in messages from other sessions
* Fixed a freeze when a CLAUDE.md or rule file imports thousands of missing files
* Fixed start-up freezing for seconds when a settings file has tens of thousands of problems; the dialog now lists 200 per file and counts the rest
* Fixed a freeze when thousands of files changed at once and a hook matcher listed thousands of names
* Fixed @-mentions of a numbered Markdown heading in a non-Latin script attaching one line instead of the file
* Fixed `/eval-builder` reviews failing with "unable to read data link" on Macs where the selected Xcode has been deleted
* Fixed the notice after `/model opus` or `/model sonnet` being cut off in narrow terminals when your organization allows only an older version
* Fixed background subagents not showing in their row, finish line and `/tasks` that they switched models
* Fixed `/remote-control` and `--remote-control` failing to start with a name over 500 characters: the title is now its first 200
* Fixed a "Remote control enabled" notification being sent when Claude Code restarted by itself
* Fixed long field descriptions in MCP server forms being cut to one line in fullscreen: the focused field's description now wraps
* Fixed renaming a mod in `plugin.json` during a session giving no sign that the new name needs a restart
* Fixed the `/sandbox` auto-allow description, `/powerup` lessons and spinner tips that described behavior Claude Code no longer has
* Fixed `claude daemon --help` naming `~/.claude` for the background service's config and log files when `CLAUDE_CONFIG_DIR` is set (anthropics/claude-code#97680)
* Fixed background sessions changing the terminal title when opened with `CLAUDE_CODE_DISABLE_TERMINAL_TITLE` set
* Fixed the name of a background skill with multi-line arguments being cut at its first line in the exit dialog
* Fixed a broken character at the end of `/branch` names and of long subagent messages in Remote Control when the text was cut at an emoji
* Fixed `/plugin` saying "today" for plugins and skills last used yesterday, and `claude doctor` showing the UTC date of the last update
* Fixed commands and skills with non-English names, such as `/배포` or `/déployer`, not being highlighted in the prompt
* Fixed the spinner flickering when a verb in the `spinnerVerbs` setting has a line break (anthropics/claude-code#120772)
* Fixed a freeze when an SDK host set an MCP server whose settings were nested thousands of levels deep; such a server is now refused with an error
* Fixed `claude plugin eval` showing runs that cost under half a cent as \$0.00
* Fixed the `/stats` activity chart starting the week on Sunday for people whose calendar starts on Monday or Saturday (anthropics/claude-code#55915)
* Fixed the debug log calling a long freeze a likely sleep when the computer had stayed awake
* Fixed the book comparison in `/stats` not saying that it means a book (anthropics/claude-code#118526)
* \[VSCode] Fixed usage events being sent before a folder is trusted when its settings set `DISABLE_TELEMETRY`, `DO_NOT_TRACK`, `CLAUDE_CODE_DISABLE_NONESSENTIAL_TRAFFIC` or a third-party provider
* \[VSCode] Fixed Claude taking a window reload as your go-ahead when you had asked it to wait
* \[VSCode] Fixed turns made in a terminal being lost when you closed or reloaded the same session in VS Code while it still waited on a plan, question or permission prompt
* \[VSCode] Fixed Cmd+A or Ctrl+A in the chat sometimes selecting the whole open file, which a cut then emptied (anthropics/claude-code#122638)
* \[VSCode] Fixed words that you replaced in a proposed diff from the Search view being lost when you accepted the edit
* \[VSCode] Fixed a message being lost when you send it while a remote window is disconnected and then reload the window
* \[VSCode] Fixed Console sign-ins without an API key: an expired one now opens the sign-in screen, "Account and usage" shows the email and organization, and open windows notice a sign-out or account change in another window or a terminal
* \[VSCode] Fixed rare cases where Claude's edit was added as an unsaved change to a file that you weren't typing in
* \[VSCode] Fixed the session list freezing all extensions for up to a minute when a project has thousands of sessions recorded from another folder (anthropics/claude-code#119589)
* \[VSCode] Fixed a rare case where lines that Claude added to a file appeared twice
* \[VSCode] Fixed copying and cutting text selected in the chat sometimes doing nothing, or copying or cutting a line of an open file instead
* \[VSCode] Fixed a session left in Manual mode in the terminal opening in Auto mode when continued in the panel
* \[VSCode] Fixed Enter approving a waiting permission prompt instead of sending a typed side question after a click on a reply
* \[VSCode] Fixed opening cloud sessions: a session not opening after Remote Control was turned off for it, a session leaving the Cloud list when opening was cancelled while git looked for its branch, and a second click doing nothing after a failed open; added a Try again button
* \[VSCode] Fixed a cloud session that was in Plan mode opening in Auto or Bypass permissions mode
* \[VSCode] Fixed unsent comments on a plan, and a reason typed on a permission prompt, being lost when the window reloads
* \[VSCode] Fixed `/code-review` of a pull request and `/code-review --fix` being blocked in Manual mode instead of asking for permission
* \[VSCode] Fixed some MCP tool calls timing out after 60 seconds while you were still filling in the server's form
* \[VSCode] Fixed signing in not helping a new session when `CLAUDE_CODE_OAUTH_TOKEN` is set and refused
* \[VSCode] Fixed a collapsed and re-expanded permission prompt being approved by typing after inserting an @-mention from the editor
* \[VSCode] Fixed the MCP servers dialog waiting forever, with no error, when a sign-in was refused or canceled
* \[VSCode] Fixed the chat showing nothing when a `SessionStart`, `UserPromptSubmit`, `PostToolUse` or `Stop` hook fails
* \[VSCode] Fixed a number and Enter answering two of Claude's questions at once, or submitting early, after you typed an "Other" answer
* \[VSCode] Fixed Stop sometimes being ignored when pressed right after sending a message
* \[VSCode] Fixed Autosave not saving your file before Claude's `cat` or `sed` commands after you switched models or asked a `/btw` question
* \[VSCode] Fixed a new session disappearing if you switched sessions while its attachment was still loading
* \[VSCode] Fixed the blinking dot beside a running tool redrawing the whole window at every frame (anthropics/claude-code#121094)
* \[VSCode] Fixed Enter not sending your message after you clicked the message box to close a permission prompt's menu, in the new look
* \[VSCode] Fixed a session reopening in Bypass permissions after `/clear`, instead of the mode you had picked, when new sessions start in Bypass
* \[VSCode] Fixed turns made in a terminal going missing in the panel if the terminal compacted right after a hook with no output or used "Summarize up to here"
* \[VSCode] Fixed a cloud session that is still working or waiting for your input looking finished when you open it
* \[VSCode] Fixed a task not continuing after a window reload when you had started it by queuing a message and pressing Esc
* \[VSCode] Fixed sessions that moved into a git worktree outside `.claude/worktrees` missing from the session history (anthropics/claude-code#81024)
* \[VSCode] Fixed a raw "SDK auth failed" error for MCP servers that don't accept sign-ins from Claude Code: the MCP dialog now says so up front and what to do instead
* \[VSCode] Fixed Claude no longer getting the selected code or open file after safeguards flagged a message
* \[VSCode] Fixed the panel freezing for seconds when opening the steps of a subagent that made many file edits (anthropics/claude-code#107366)
* \[VSCode] Fixed Claude sending you to a terminal to sign in to an MCP server instead of to `/mcp`
* \[VSCode] Fixed one Cmd+W sometimes closing two Claude tabs on macOS
* \[VSCode] Fixed cloud sessions failing to open with "A dynamic import callback was not specified" in older VS Code versions
* \[VSCode] Fixed `/fork` failing with "Couldn't fork the session" right after another model was picked
* \[VSCode] Fixed a permission prompt covering the end of Claude's reply, and the chat no longer scrolling to new text afterward
* \[VSCode] Fixed screen readers reading out raw Markdown for some links, emphasis and divider lines in Claude's replies
* \[VSCode] Fixed `/fork` and "Continue in a copy" failing with "Session not found" on sessions whose saved file is larger than about 512 MB (anthropics/claude-code#118830)
* \[VSCode] Fixed Claude not seeing a command that a window reload cut off, when using an API key or a third-party provider, or with telemetry off
* \[VSCode] Fixed a closed usage limit warning coming back in every new session with usage credits on
* \[VSCode] Fixed questions you answered disappearing from the chat in Focus view
* \[VSCode] Fixed cloud sessions asking to switch to the branch you are already on, and opening with no notice when their branch has commits you haven't pulled or isn't on origin
* \[VSCode] Fixed sessions opened from the cloud showing raw JSON for web searches, thoughts without their duration, and the cloud machine's full paths in file and search rows in the new look
* \[VSCode] Fixed a hook's `stopReason` not showing when a tool or `Stop` hook stops Claude
* \[VSCode] Fixed dictation losing the last words when a space or line break was typed before they arrived
* \[VSCode] Fixed some cases of an @-mention attaching the wrong file when Claude works in a worktree and the window is open on a subfolder of the repository
* \[VSCode] Fixed inline code being cut mid-name in Chinese and Japanese replies
* \[VSCode] Fixed screen readers: NVDA staying silent when "Focus Last Message" is run again in an editor tab, and "Focus Input" and "Focus Last Message" moving focus out of the chat and back when a screen reader is already in it (anthropics/claude-code#121647)
* \[VSCode] Fixed `/code-review` not remembering your last level and `--max-findings`
* \[VSCode] Fixed the diff tab showing only the edited text for files over 64 KB on a Windows drive in older WSL versions
* \[VSCode] Fixed right-click Copy and Paste in the side bar chat doing nothing, or pasting late, while a remote connection is down or the editor's extensions are busy
* \[VSCode] Fixed a deleted session coming back after a reload when it had been moved to the background in a terminal
* \[VSCode] Fixed an old Claude process running on beside the new one after a reload or closed tab in mid-response when `claudeProcessWrapper` runs another Claude Code version (2.1.337 or later)
* \[VSCode] Fixed "Rewind code to here" being offered, and then failing, on messages sent in a cloud session
* \[VSCode] Fixed Enter adding a new line instead of running a slash command when pressed just as the command menu opened
* \[VSCode] Fixed a command you were editing on a permission card losing focus when you came back from the terminal, another tab or the command palette
* \[VSCode] Fixed the model picker still showing the fallback model after the session has switched back from it
* \[VSCode] Fixed deleting an "Untitled" session failing with "not found in any project directory" (anthropics/claude-code#122667)
* \[VSCode] Fixed a number typed after a click in the chat going to the message box instead of your half-written reply to a permission prompt
* \[VSCode] Fixed another extension's chat tab being attached to your message as an open file that doesn't exist (anthropics/claude-code#121674)
* \[VSCode] Fixed Hebrew and Arabic plans showing from the left with words out of order in the Plan tab
* \[VSCode] Fixed your own Hebrew, Arabic and Persian messages sitting at the left, and session names in those languages showing their words out of order (anthropics/claude-code#25517)
* \[VSCode] Fixed the Cloud list showing rows that could not be opened for this window's new, empty Remote Control sessions, and leaving a blank or duplicate tab open after clicking the Cloud row of a Remote Control session that is already open
* \[VSCode] Fixed the Ultracode switch showing the wrong state after a plugin ran `/effort ultracode` on a model pick, and the next effort pick undoing it (anthropics/claude-code#118864)
* \[VSCode] Fixed an empty Cloud list when the git remote spells the repository in a different letter case
* \[VSCode] Fixed an opened pinned prompt of three or four lines folding again as soon as the pointer left it (anthropics/claude-code#121450)
* \[VSCode] Fixed F6 looping between the text editor and Claude's side bar instead of reaching the rest of the window
* \[VSCode] Fixed diffs in the new look missing their line numbers and surrounding lines in a session opened from the cloud
* \[VSCode] Fixed edits showing only the edited text, and saving not accepting them, when the file's path contains `.asar` inside a longer name
* \[VSCode] Fixed sessions returning to the list after archiving many at once
* \[VSCode] Fixed Rewind in the new look saying that the session will be forked when you rewind code and conversation while Claude is working
* \[VSCode] Fixed the new look not marking a command as failed when its error message was in a non-Latin alphabet
* \[VSCode] Fixed links being cut short when the address itself holds Chinese or Japanese punctuation
* \[VSCode] Fixed the question about a blocked site showing as a large card, away from its command, when several were blocked in one turn
* \[VSCode] Fixed clicking the edge of "Tell Claude what to do instead" focusing Yes instead of the text field
* \[VSCode] Fixed an old prompt suggestion coming back after a background task's turn
* \[VSCode] Fixed the fast mode icon being wrong until the next prompt after `/fast` in another session, in a new session, or after a model change
* \[VSCode] Fixed the Plugins dialog's search not finding a plugin when its name is typed with spaces instead of hyphens
* \[VSCode] Fixed Ctrl+O in the chat not opening VS Code's Open File when there is no thinking to expand (anthropics/claude-code#114364)
* \[VSCode] Fixed cutting a double-clicked word in the message box also removing the space or line break beside it
* \[VSCode] Fixed the panel blaming the folder trust check when Claude Code can't run on the computer's processor (anthropics/claude-code#122702)
* \[VSCode] Fixed arrows drawing as filled wedges in the new look's Mermaid diagrams that have a class named `root`
* \[VSCode] Fixed the integrated terminal's tab showing the version number instead of the session name after `claude --resume` on macOS (anthropics/claude-code#97951)
* \[VSCode] Fixed the session list and the chat having the same tab name after "View: Move View" moved both to the Panel
* \[VSCode] Fixed "Drop to attach as context" staying on the side bar chat after Shift was let go during a drag
* \[VSCode] Fixed the agent map showing the session's model on the card of a foreground or nested subagent, or a skill that runs as one, before its first reply
* \[VSCode] Windows: Fixed the "Git Bash wasn't found" notice not showing in a new session when a SessionStart hook ran in PowerShell
* \[VSCode] Fixed orange boxes around Chinese and Japanese punctuation in diffs of Markdown files (anthropics/claude-code#72428)
* \[Claude Code on the web] Fixed the message box disappearing from some cloud sessions you had used before when they couldn't start again; you can now often keep writing there
* \[Claude Code on the web] Fixed Claude often being unable to open a pull request from a cloud session after its github.com repository was renamed or moved to another owner
* \[Claude Code on the web] Fixed Code Review's automatic tips and skipped-review notices needlessly waking Claude in cloud sessions that watch a pull request, which counted toward your usage
* \[Claude Code on the web] Fixed `pip install -r` with pinned package versions sometimes breaking `import requests` in cloud sessions, even though the install reported success
* \[Claude Code on the web] Fixed many scheduled tasks running without the Claude Docs connector even though it was turned on for them
* \[Claude Code on the web] Fixed cloud sessions that watch a pull request sometimes being told that checks passed on an outdated commit while the newest commit's checks were still running
* \[Claude Code on the web] Fixed Claude missing the end of a successful command's output when the command printed more than 30 KB
* \[Claude Code on the web] Fixed scheduled tasks sometimes not notifying you of a result that came soon after a short message from Claude, such as "On it"
* \[Claude Code on the web] Fixed messages sent soon after a cloud session couldn't clone its repository often going unanswered; Claude now usually starts for them, though often without the repository
* \[Claude Code on the web] Fixed network secrets that Claude asks for often failing to save in long cloud sessions; most of these saves now go through
* \[Claude Code on the web] Fixed Docker sometimes failing to start, and sometimes interrupting Claude, in cloud sessions that start from a cached environment where Docker had already run
* \[Claude Code on the web] Fixed the Git providers page asking some people to sign in to GitHub again when their sign-in had only expired; it now tries to renew it first
* \[Claude Code on the web] Fixed some shared cloud session links saying the session couldn't be found or loaded when you only need to connect GitHub; the page now usually has a Connect GitHub button
* \[Claude Code on the web] Fixed a one-time scheduled task's page saying Completed while its run was still going or after it had failed; it now usually shows the run's real status
* \[Claude Code on the web] Fixed Claude often asking you to approve a cloud environment change that was then refused because it included a site that can't be added
* \[Claude Code on the web] Fixed a wait of several seconds before Claude started on some messages when you came back to a cloud session a while after closing its claude.ai page
* \[Claude Code on the web] Fixed some notifications asking you to approve a permission request you had just answered, when Claude asked for several in a row
* \[Remote Control] Fixed the Stop button sometimes missing when you open or reload a session at claude.ai/code during a very long turn, or while Claude waits on some prompts at your computer
* \[Remote Control] Fixed sessions whose computer disconnected while Claude was working often looking finished in the claude.ai session list; they now usually show a warning mark
* \[Remote Control] Fixed the Changes pane at claude.ai/code showing only the names of new files Claude created; it now usually shows and counts their lines, marked as possibly outdated
* \[Remote Control] Fixed Rewind and Edit being offered on claude.ai in many sessions that can't be rewound from there; they're now usually greyed out, with a tip on what to do instead
* \[Remote Control] Fixed new sessions looking as if Claude were working while still waiting for your computer; after a few seconds, claude.ai/code now says it's connecting to your computer
* \[Claude Tag] Fixed Claude often not seeing a table you paste into a Slack message when it was already working in that thread, channel or direct message; it now gets the table with your text

**2.1.358**

December 24, 2026

* Windows: Improved auto mode to check an `rm` in Git Bash whose target isn't written out, such as `cd out && rm -rf *`, instead of asking or refusing

**2.1.357**

December 23, 2026

* Bug fixes and reliability improvements

**2.1.356**

December 22, 2026

* Bug fixes and reliability improvements

**2.1.355**

December 22, 2026

* Bug fixes and reliability improvements

**2.1.354**

December 21, 2026

**Added**

* Added Claude Opus 5.6 (`claude-opus-5-6`), now the default Opus model on most plans and providers — 1M context, $4/$20 per Mtok
* Added Claude Sonnet 5.6 (`claude-sonnet-5-6`), now the default Sonnet model on most plans and providers — 1M context, $2/$10 per Mtok
* Added fast mode for Opus 5.6 on Google Cloud's Agent Platform (Vertex) and Claude Models on Google Cloud (Anthropic managed)
* Added sending local files to connectors that support it (terminal, VS Code, desktop app; not `-p`). Claude asks before the first file to each. On Team and Enterprise, an owner turns on File transfers
* Added saving files that connectors offer, in `connector-downloads` under `~/.claude/projects` (terminal, VS Code, desktop app; not `-p`). On Team and Enterprise, an owner turns on File transfers
* Added Shift+Up/Down (Apple Terminal: Ctrl+X then = or -) to set effort (on clouds, newest models only); not on Claude apps gateway or Claude API with telemetry off (anthropics/claude-code#61904)
* Added `sandbox.filesystem.ask`: paths that sandboxed commands can't open until you allow them on a prompt
* Added a notice when you resume a conversation in a terminal while it's still open in the desktop app or another terminal, because the two can't see each other's work
* Added a start-up warning and a `/status` line when auto memory's `MEMORY.md` is over its 200-line or 25KB load limit
* Added horizontal scrolling with the mouse for wide tables and code blocks in fullscreen, except on third-party providers; set `CLAUDE_CODE_HORIZONTAL_SCROLL=0` to wrap them instead
* Added image thumbnails to the fullscreen transcript in iTerm2 3.7.9 and later, except in tmux and on third-party providers
* \[VSCode] Added optional system notifications to the new look for when Claude needs you while you're in another window (turn on `claudeCode.systemNotifications`)
* \[VSCode] Added a dismissible warning when `DISABLE_PROMPT_CACHING` or a per-model variable such as `DISABLE_PROMPT_CACHING_OPUS` turns prompt caching off
* \[Code Review] Added optional monthly spend limits per repository in Code Review admin settings: set a default for each repository, or a limit for just one, so a busy one doesn't use up your budget

**Changed**

* Changed Opus 5.5 and Sonnet 5.5 picks saved to your account to move to 5.6 (on Enterprise, once an admin allows it); model IDs in settings stay. To go back, use `/model claude-opus-5-5`
* Changed effort to start at medium on Opus 5.6 and Sonnet 5.6: a level or auto-compact window you saved for Opus 5.5 or Sonnet 5.5 doesn't carry over. Set it again with `/effort` or `/autocompact`
* On Enterprise plans, Opus 5.6 and Sonnet 5.6 are off at first, and an admin can turn them on. `opus`, `sonnet` and saved 5.5 picks then use them; the default stays on Opus 5.5 until January 5, 2027
* Opus 5.6 and Sonnet 5.6 aren't available yet on Amazon Bedrock's Mantle endpoint (`bedrock-mantle`)
* Changed new sessions with fast mode on, in the terminal and VS Code, to stay on Opus 5.5 where Opus 5.6 can't run fast; pick Opus 5.6 in the model menu to switch
* Changed the default Opus to one that requires data retention, unless your organization is confirmed for zero data retention with it; to stay on Opus 5.5, set `ANTHROPIC_DEFAULT_OPUS_MODEL`
* Changed the Claude apps gateway to stay on the 5.5 models: `auto_include_builtin_models` leaves out Opus 5.6 and Sonnet 5.6, which are refused until an admin lists them under `models`
* Changed the default model on Microsoft Foundry to Sonnet 5.6. Deploy `claude-sonnet-5-6`, or set `ANTHROPIC_DEFAULT_SONNET_MODEL` to a model you have deployed
* Changed Amazon Bedrock to stay on an older Opus and Sonnet in the EU, Japan and Australia while they have no 5.6 profile; `ANTHROPIC_BEDROCK_REGION_PREFIX=global` moves all models to global profiles
* Changed Opus and Sonnet to 5.6 on Google Cloud's Agent Platform and most Bedrock regions. With no quota, requests fail or hang: set `ANTHROPIC_DEFAULT_OPUS_MODEL` and `ANTHROPIC_DEFAULT_SONNET_MODEL`
* Changed `sonnet` and `opusplan` to Sonnet 5.6 in most Bedrock regions (was 4.5) and on Claude Platform on AWS (was 4.6), which turns the to-do list off; `CLAUDE_CODE_ENABLE_TODO_TOOLS=1` keeps it
* Changed terminal and VS Code sessions moved to Sonnet 5.6 on Amazon Bedrock to start in auto mode if no mode is set; set `disableAutoMode` to `"disable"` to stop it
* Reverted letting `SubagentStop` hooks block structured output or read it in `last_assistant_message` (added in 2.1.353); use a `PreToolUse` hook on `StructuredOutput`
* Updated the `/claude-api` skill for Opus 5.6 and Sonnet 5.6, with migration and prompting guidance, and to offer a one-line install of the `ant` CLI on Linux, WSL and macOS
* On Amazon Bedrock, a full model ID such as `claude-opus-5-6` can go to the `global.` profile if your region has none; to stay in your region, map it to a regional profile in `modelOverrides`
* Changed Claude Platform on AWS, Claude Models on Google Cloud (Anthropic managed) and Amazon Bedrock (Mantle) to switch to an older Opus or Sonnet when your account lacks the new one
* Changed `enforceAvailableModels` to keep the previous default model when the list allows it but not the new one, instead of taking the first entry
* Changed skills and commands with `model: opus`, `sonnet` or `haiku` on Amazon Bedrock, Google Cloud's Agent Platform and Microsoft Foundry to use the session's version of that family
* Changed the 5.6 models on Google Cloud's Agent Platform to use the region set for 5.5 (5.5 stays if it lacks them), unless `VERTEX_REGION_CLAUDE_5_6_OPUS` or `VERTEX_REGION_CLAUDE_5_6_SONNET` is set
* Changed `/fast` in the terminal on Google Cloud's Agent Platform to switch to Opus 5.6 where it can run fast
* Changed `"fastMode": true` in `--settings`, which Opus 5.5 ignored on Google Cloud's Agent Platform, to run Opus 5.6 fast there at double the price (`global`, `us` and `eu` regions; no notice in `-p`)
* Changed (breaking) `sonnet`: Sonnet 5.6 gives an error if `CLAUDE_CODE_EXTRA_BODY` sets thinking to `disabled` or `between_tools`; drop that setting, or pin Sonnet 5.5, which accepts `between_tools`
* Changed MCP sign-ins that Claude starts to finish from your browser again, without the second question in Claude Code that 2.1.353 added
* Changed `mcp_tool` hooks to retry, so they may run twice, instead of blocking when their server restarts or its connection keeps dropping; set `"onFailure": "block"` to block if the retry fails
* Changed managed `PostToolUse` hooks: a failed tool call now stays an error when they rewrite its output, so they can't turn it into a success
* Changed Bedrock requests with betas off or after a failed stream to wait up to 15 minutes and retry less, unless `CLAUDE_CODE_RETRY_WATCHDOG` is set; `CLAUDE_STREAM_IDLE_TIMEOUT_MS=300000` undoes it
* Changed plugins installed from npm to need npm 7 or later; a wrapper around `npm` has to pass on `NODE_OPTIONS` and stay in the same folder
* Changed `forceLoginOrgUUID`: with `forceRemoteSettingsRefresh`, some sessions with a login from another organization no longer start; run `claude auth logout`, then `claude auth login`
* Changed `/rewind` to keep the current permission mode when you pick a prompt from before a resume or `/branch`; a plan mode prompt still turns plan mode on (anthropics/claude-code#104342)
* Changed @-mentions to leave out some symlinks that lead outside the project; to attach one, add a `Read` allow rule for the file that it leads to
* Changed status summaries and `--bg` names to send an `inference_geo` set in `CLAUDE_CODE_EXTRA_BODY`, using the session's model if the small model (`ANTHROPIC_DEFAULT_HAIKU_MODEL`) is Haiku 4.5
* Changed detailed beta tracing so that `OTEL_LOG_ASSISTANT_RESPONSES=0` also leaves `response.model_output` off request spans; unset it or set it to `1` to keep the attribute
* Changed most animations to hold still on Linux when GNOME is set to reduce motion. To bring them back, turn off "Reduce motion" in `/config`
* Changed cloud and Remote Control sessions to skip a connector with a reserved name, such as `workspace`, when the connector list updates, as they do at startup. Rename the connector to use it
* Windows: Changed project agents, commands and `.mcp.json` files that link to a network share to load once the folder is trusted
* Removed the "Sandbox blocked" line above the input: blocked sites show under the command that was blocked, and the notice that a background command ended gives their number
* Self-hosted runner: Changed the error for a refused repository setting to name the file and the entry. Update alerts that match the old text: look for `[runner:session] repo-committed`
* Self-hosted runner: Changed the default Opus and Sonnet; without access or quota, sessions can fail, hang or switch model. Set both `ANTHROPIC_DEFAULT_OPUS_MODEL` and `ANTHROPIC_DEFAULT_SONNET_MODEL`
* Self-hosted runner: Those two variables don't cover a session sent `claude-opus-5-6` by name. If your gateway lacks it, add it, or set `"fallbackModel": ["claude-opus-5-5"]` in the runner's settings
* \[VSCode] Changed Session history in an editor tab to open the picked session in a new tab while Claude is working, so closing that tab no longer stops the work
* \[VSCode] Changed chat text in the new look to use your theme's text color instead of a stronger one, with bold one step stronger (anthropics/claude-code#118341)

**6 improvements**

* Improved `/goal`: it takes up to 8,000 characters, up from 4,000, Claude stops sooner once the goal is met, and it says when only a limit such as "or stop after 20 turns" ended the goal
* Improved subagents after you decline one of their tool calls: they're less likely to look for another way to do it
* Improved subagents resumed after your plan's usage limit: they're now told that files may have changed, so they're less likely to overwrite edits you made during the wait
* Improved sandbox permission prompts in fullscreen mode: you can now click a choice to answer, as well as press its keys
* Improved `/doctor prompt-audit` to check saved memories and find writing-style rules, such as "sacrifice grammar", that make Claude's writing worse
* \[VSCode] Improved the sandbox question under a blocked command: text typed while it has focus goes to the message box, and isn't lost when the question closes

**99 bug fixes**

* Fixed `claude -p --json-schema` and workflow agents with a schema reporting success when the content filter stopped the reply (regression in 2.1.353)
* Fixed updates through npm failing on Linux and macOS when the home folder's path has a backslash (regression in 2.1.353)
* Fixed `/code-review --base <branch>` often reviewing that branch instead of your own changes (regression in 2.1.349)
* Fixed subagents limited to Read, Grep and Glob receiving your recent messages in auto mode (regression in 2.1.347)
* Fixed deleting a background session removing its worktree along with the uncommitted changes of another stopped session that was started inside it
* Fixed a background subagent with its own worktree editing your main checkout if it had changed nothing yet and was resumed after a usage limit or its turn limit
* Fixed worktrees and branches of finished agents sometimes being left behind when several agents end at the same time
* Fixed saves over sshfs emptying or corrupting a file when the server could not store the new content; the save now fails and the old file is kept
* Fixed the late or missing warning in the terminal when a broken link or a file in `~/.claude/projects` stops a conversation from being saved: it now shows at the first failed save and names the folder
* Fixed pressing Up after you queued a slash command such as `/clear` and then a message: it joined the two, so the message was never sent
* Fixed `claude -p` sometimes exiting before a background subagent reported back, when its Monitor or background command ended or it got a message just as it finished
* Fixed `claude -p` stopping background subagents and workflows after 10 minutes while a scheduled wakeup still kept the run open
* Fixed `claude -p` sometimes staying open after background work had finished, and then ending on a second answer, because of a fallback timer that Claude had set
* Fixed `claude -p` sometimes printing no reply when it was stopped by SIGTERM or Ctrl+C while waiting for background work
* Fixed `claude -p` exiting 1 with "No messages returned from query" when a usage-limit update arrived after the result (anthropics/claude-code#103253)
* Fixed `claude -p --json-schema` returning no structured output when `--agent` names an agent with a `tools` list
* Fixed prompt cache misses after a restart in `claude -p` and Agent SDK sessions, caused by a hint about charts in the system prompt that came and went
* Fixed a subagent losing the result of its own subagent if that ran over two minutes, in cloud sessions
* Fixed Claude blindly repeating a tool call after a cloud session was shut down mid-reply: it's now told that the call had started and its outcome is unknown
* Fixed Claude stopping partway to ask what to do when you request more subagents than can run at once: it now starts the rest as others finish
* Fixed Claude sometimes launching the next batch of subagents right after you stop all agents with Ctrl+X Ctrl+K
* Fixed the web search limit not resetting for running subagents after you send a follow-up message in the desktop app, VS Code and cloud sessions
* Fixed `claude stop`, `attach`, `logs`, `respawn` and `rm` not accepting the full session ID that `/status` shows
* Fixed the reply box in `claude agents` closing when the list re-sorted, which sent the rest of the reply to a new or different session
* Fixed reminders and `/loop` running twice when a session is open in two windows: they now run once, in the window you last wrote in
* Fixed Claude sometimes starting again by itself while a `/goal` is active: within a minute after you press Esc, or at a check-in after a usage limit resets when you've turned off auto-continue
* Fixed `/goal` not setting a goal, or losing the file, when sent with a file attached in cloud and Remote Control sessions
* Fixed `claude --model default` failing on Amazon Bedrock, Google Cloud's Agent Platform and Microsoft Foundry when the default model isn't enabled
* Fixed turns failing on Foundry, Bedrock and Vertex when a model alias and its `--fallback-model` or `fallbackModel` list were all unavailable: an older version of the model now answers
* Fixed skills and commands with `model: opus` or `sonnet` using the session's model when `availableModels` or your organization allows only an older version
* Fixed the offer of a newer model on Bedrock and Vertex: a Yes could move a pinned model to another region, such as from `eu.` to `global.`, and the offer came back if project settings pin the model
* Fixed `/model` replacing a saved alias such as `sonnet` or `opus[1m]` with a fixed model ID when you pressed Enter on its row with a third-party provider, so it stopped following newer models
* Fixed picking Sonnet in `/model` on Microsoft Foundry or Bedrock Mantle making later sessions fail when the newest Sonnet isn't available
* Fixed requests failing when a Claude apps gateway lists a model only under a provider's ID, such as `eu.anthropic.claude-opus-5-5`, and `haiku` and background requests when it lists only Haiku 5.5
* Fixed conversations on the default model sometimes switching models when the login expired partway through and was renewed with `/login`
* Fixed a session staying on a skill's or command's `model`, meant for one turn, after you move it to the background or use `--continue` or `--resume`
* Fixed fast mode staying on for the rest of the turn and in subagents after it was switched off
* Fixed long replies on Microsoft Foundry and Google Vertex AI being cut off after 5 minutes while the server was still sending keep-alive pings
* Fixed long answers on Amazon Bedrock never arriving, or being given up after 5 minutes and requested again, with `CLAUDE_CODE_DISABLE_EXPERIMENTAL_BETAS` set or after a stream fails
* Fixed every message and `/compact` failing with "does not support image input" after an image reached a model that takes none; it now answers without images instead of using `--fallback-model`
* Fixed an API error when a damaged PNG was read or pasted, and good images being dropped from the conversation when the Claude API refused a damaged one beside them
* Fixed every later message failing behind some gateways after a command printed NUL bytes, as `find -print0` does
* Fixed sign-in failing for some MCP servers that use Microsoft Entra ID, because Claude Code added a slash to the server's address
* Fixed `claude mcp login` signing you out of the MCP server when run without a terminal, such as in CI or over `ssh` without `-t`
* Fixed `/mcp` and `claude mcp list`, `get` and `login` showing raw HTML when an MCP server answers client registration with an error page; they now say what to check, such as the API key
* Fixed `mcp_tool` hooks sometimes being skipped just after their MCP server's session expired, mainly in `claude -p` and the SDK, and staying off after a remote HTTPS server had refused connections; set `"onFailure": "block"` to block the action when the hook gives no answer
* Fixed SessionStart, Setup, CwdChanged and FileChanged hooks being skipped when the config folder is read-only
* Fixed prompt hooks giving no verdict behind a gateway that doesn't serve the default model yet: they now also try the older model that the conversation falls back to
* Fixed a plugin newly enabled in server-managed settings staying off in VS Code and the desktop app while older settings were cached
* Fixed a missing warning for MCP deny and ask rules with a `C:/` path and no parameter name, and Claude not being told when a rule it saves, such as a `Write(path)` deny rule, won't work
* Fixed auto mode blocking safe actions behind gateways that send the stop reason `END_TURN` in capitals
* Fixed auto mode asking for permission when `cp`, or `sed -n` with `$` or a pattern, only reads a file through a symlink that leads out of the working directories
* Fixed auto mode making parallel subagents repeat Claude in Chrome actions when they work on different sites
* Fixed memory growing with every tool call in auto mode in repositories with many tracked branches
* Fixed needless Bash permission prompts on Bedrock, Vertex, Foundry and gateways: for a `cd` and then only allowed reads when a `Read` deny rule is set, and for `$$(` that is only text
* Fixed `/permissions` sometimes showing none of a project's saved rules in an open session
* Fixed Claude asking you to approve entering a worktree, then failing with "Cannot enter an existing worktree", in sessions that started outside a git repository
* Fixed some healthy worktrees being refused, with advice to remove their `.git` entry, when `git` was briefly slow to answer, as on a busy Windows machine
* Fixed `grep` in the Bash tool hiding lines or keeping blank ones with filters such as `grep -vE '(^#|^\s*$)'`
* Fixed `module`, `ml` and `spack` not being found in Bash commands on accounts that have no `~/.bashrc` or `~/.zshrc`
* Fixed `fnm use` having no effect in Claude Desktop's Code tab on Macs with fnm set up in `~/.zshrc`
* Fixed Claude not being told that a command's long output was cut when it couldn't be saved, or that Grep and Glob results are partial when a message sent with "Send now" stopped the search
* Fixed sandboxed commands sometimes failing to start on Linux when several sessions run at once, and continuing to run on macOS after Claude Code was killed or crashed
* Fixed a cause of unexpected logouts: an idle session renewing its login while a sleeping laptop was briefly awake
* Fixed every prompt failing with a 401 once the sign-in expired, when a leftover `.oauth_refresh.lock` folder had a file in it
* Fixed your subscription plan not being saved after a brief server or network error during sign-in, which could make Sonnet the default model
* Fixed `/usage` Stats showing token totals two to three times too high: each response now counts once, so your totals drop; saved ones are corrected for days whose transcripts are still on disk
* Fixed `/usage` Stats leaving out Workflow agents and the start of sessions whose transcript is over 100 MB
* Fixed `/feedback` saving a file instead of sending your report, and the session survey not showing in VS Code, on a Console sign-in without an API key
* Fixed Macs failing to connect with `NODE_OPTIONS=--use-system-ca`: on every OS it now keeps the built-in certificates, unless `CLAUDE_CODE_CERT_STORE=system` is set (anthropics/claude-code#91426)
* Fixed push notification switches in `/config` overwriting each other's value across devices, and not saving after the sign-in expired; a failed save now shows a warning
* Fixed a queued message taking the lines you had selected in your IDE for your next message
* Fixed CLAUDE.md imports that go through a link to a file outside the project being left out without asking (anthropics/claude-code#113267)
* Fixed background command and monitor output staying in the temp folder after a normal exit with `--no-session-persistence` or `CLAUDE_CODE_SKIP_PROMPT_HISTORY`; background sessions keep theirs
* Fixed the end of a long prompt being cut off below the task list in fullscreen mode
* Fixed Claude Desktop's Code tab asking for permission to read a file that you attached while Claude was working
* Fixed Claude Desktop's Code tab showing no diff for files that a shell command edited when a `PostToolUse` hook runs for Bash, and sometimes ignoring a project's `alwaysThinkingEnabled` setting
* Fixed model switching failing, and auto mode blocking a command, in Claude Desktop after a third-party provider's token expired
* Linux: Fixed some copied text, such as certificates and Perl code, not pasting in other apps on Wayland when `wl-copy` is installed
* Remote Control: Fixed a failed start deleting a returning session's worktree and unpushed commits. Folders from a `WorktreeCreate` hook stay too; if that hook then fails, back up and remove the folder
* Remote Control: Fixed files sent from sessions served by `claude remote-control` not opening in the Claude mobile apps
* Remote Control: Fixed sessions looking idle in the Claude apps after an API error or usage limit, or appearing to keep working after Claude Code couldn't load your organization's required settings
* Remote Control: Fixed faults under `ALL_PROXY` alone: a bare domain in `NO_PROXY` not covering its requests, slow quitting behind a silent proxy, and a stray `%` in a proxy login stopping start-up
* Windows: Fixed long commands being refused or failing to start: Bash over about 30,000 characters, such as one that writes a long file, and PowerShell over about 32,000
* Windows: Fixed "EMFILE: too many open files" errors in auto mode in repositories with hundreds of git worktrees (regression in 2.1.348)
* Windows: Fixed some Grep and Glob searches, mostly in subagents, failing with "Refusing to search" when a relative `Read` deny rule is set
* Windows: Fixed Claude's reply briefly disappearing or showing late when a background task or queued prompt started the next turn
* Windows: Fixed `/desktop` and `claude --desktop` saying that Claude Desktop isn't installed on PCs where company policy blocks registry tools
* Self-hosted runner: Fixed `git status`, `git diff` and other git reads failing without workspace trust on a split index, unless `index.sparse` is in use too (regression in 2.1.353)
* Self-hosted runner: Fixed start-up reporting `found <none>`, as if git were missing, when `git --version` fails or hangs, for example on a malformed git config file
* \[VSCode] Fixed number keys not answering permission prompts from the message box: type the number, then press Enter to confirm (anthropics/claude-code#117825, anthropics/claude-code#118211)
* \[VSCode] Fixed a case where saving a terminal diff to accept it lost Claude's edit or unsaved text you had typed in the file
* \[VSCode] Fixed an unsent prompt in the side bar sometimes being lost when VS Code crashes or is closed and reopened
* \[VSCode] Fixed Claude finishing a rewound prompt, or redoing a rewound edit when a background task ended, in the original session that you had rewound from
* \[VSCode] Fixed Rewind leaving out prompts from before a compaction after a window reload (see "Show older messages" in its list), and rewind or fork just after `/compact` losing skills and `/goal`
* \[VSCode] Fixed plan mode being lost on a rewind or fork at a session's first prompt, or turning into auto mode when a new session with an unsent message is reloaded or moved to another window
* \[VSCode] Fixed the chat jumping to the end when you answer a permission prompt or question after scrolling up, and the new look scrolling away from what you read when a command finished
* \[VSCode] Fixed the panel giving no sign that a failed request is waiting to be retried when the new look is off
* \[Remote Control] Fixed some sessions ending for good if you opened them while your computer had been asleep for several hours; they can now continue once it wakes up

**2.1.353**

December 18, 2026

**Added**

* Added `earlier_results` to `claude -p --output-format json`: the answers of earlier turns, when background work starts another turn
* Added `ctrl+x d` to deny a blocked site or command and go on to the next prompt
* Added image thumbnails to the fullscreen transcript in Ghostty and kitty, except on third-party providers; click to enlarge, or set `CLAUDE_CODE_IMAGE_THUMBNAILS=0` to turn them off
* Added tooltips that show a link's address on hover in fullscreen, except on third-party providers
* Added a hand pointer over buttons and links in fullscreen in Ghostty, kitty and foot, except on third-party providers
* Added retirement warnings for Claude Opus 4.1, which retires on Bedrock on January 8, 2027 and was retired on Vertex on September 14, 2026; use `/model` to switch
* Added a Claude in Chrome section to `claude doctor` that shows when your organization's policy disables it and names the policy key
* Added `claude doctor` warnings on macOS and Linux for Windows-style sandbox paths in your own settings, and for a managed `sandbox.enabled: false` that turns off your own sandbox setting
* Mods: Added an `{ asApp: true }` option to `$.mcp.call`, to call MCP tools marked app-only (`_meta.ui.visibility: ["app"]`), which stay hidden from the model
* Self-hosted runner: Added support for Claude Tag configurations on self-hosted environments through `claude self-hosted-agent-proxy` (public beta, Linux)
* Self-hosted runner: Added `--hide-token-from-sandbox` (not on Windows), which gives commands in the Bash sandbox a stand-in for the session token
* \[VSCode] Added `/plugin install <plugin>@<marketplace>` and `/plugin install <plugin> --marketplace <source>`, which open that plugin's install step
* \[Claude Code on the web] Added `with-network-secrets` for cloud environment setup scripts: put it before a command to use the environment's network secrets, such as for your company's own registry
* \[Code Review] Added a "Pull request" choice to the cost CSV in Code Review admin settings: one row for each pull request reviewed in the dates you choose, with its review count and cost

**Changed**

* Skills from MCP servers are now generally available
* Changed `x-api-key` on requests with `ANTHROPIC_AUTH_TOKEN` and a custom `ANTHROPIC_BASE_URL`: only `ANTHROPIC_API_KEY`, `apiKeyHelper` or a custom header sets it; set one if your proxy answers 401
* Changed auto mode to show Claude the block rules from your settings (`permissions.deny`, `autoMode.soft_deny`, `autoMode.hard_deny`), on every provider, so it runs into them less often
* Changed MCP sign-ins from a link that Claude gives you: after you finish in your browser, Claude Code asks you to confirm, with No selected; sessions that can't ask are sent to `/mcp`
* Changed the folder trust dialog at launch to show only the folder or repository being trusted, one warning and a docs link, in place of lists of its rules, hooks and settings files
* Changed the prompt about a site that the sandbox blocked to two short lines under the blocked call; a green line confirms a site that you allowed
* Changed a sandbox site's "always allow" to end as soon as you delete its rule in `/permissions`, with no restart, in foreground sessions
* Changed `/background` to ask first when a running sandboxed command would lose its network access
* Changed web fetches to show as a single tool call, without a subagent row under the prompt or a separate "Message from @web-fetch" line
* Changed most animations to hold still when your Mac's Reduce Motion setting is on. To bring them back, turn off "Reduce motion" in `/config`
* Changed dialogs such as `/model` to dim the transcript in fullscreen, except on third-party providers; set `CLAUDE_CODE_DIM_BEHIND_DIALOGS=0` to turn this off
* Changed invisible characters to show as `U+` codes, which copied text includes, except on third-party providers; set `CLAUDE_CODE_SHOW_HIDDEN_CHARACTERS=0` to turn this off
* Changed desktop notifications on most claude.ai accounts to show the session's name and the start of Claude's reply; to hide them, turn off "Show previews in local notifications" in `/config`
* Changed `disableAllHooks`, `disableSkillShellExecution` and `"skipWebFetchPreflight": false` in user settings to win over a project's `.claude/settings.json`, but not over `settings.local.json`
* Changed `mcp_tool` hooks to block the action they guard in some cases when their server's connection or session is lost; set `"onFailure": "continue"` on the hook to let the action go ahead
* Changed Claude Code to ask for approval when a gateway's managed settings turn on `sandbox.autoAllowBashIfSandboxed`
* Changed `claude plugin disable --all` to leave built-in plugins that are on by default alone; if an earlier run turned one off, run `claude plugin enable cc-plugin-<name>@builtin`
* Changed native installs, from January 6, 2027, to stay on their version when a release channel moves back to a release before 2.1.353; `claude install <version>` still installs it
* Removed the long notice shown in the terminal the first time you switch to auto mode
* Self-hosted runner: Changed (breaking) git reads without workspace trust to fail on a split index, which `git update-index --no-split-index` undoes, and to refuse to search submodules
* \[VSCode] Changed the sandbox's question about a blocked site to show under the command that was blocked, with short answers, in place of a card above the message box
* \[VSCode] Changed Claude's tools for listing your open tabs and reading recent terminal commands to also work with telemetry off, and the first one also on Bedrock, Vertex and Foundry
* \[VSCode] Changed the "Anthropic Console" sign-in to no longer create an API key on most setups. To create one, choose "Anthropic Console (API key)"
* \[Claude Code on the web] Deprecated connections from cloud sessions to servers that support only DSA or the original Diffie-Hellman: they end on or after January 4, 2027; update such servers by then
* \[Code Review] Changed Code Review to stop looking for errors your compiler or type checker would catch, so its comments focus on bugs that show up when the code runs

**8 improvements**

* Improved the Bash permission prompt: for an `rm -r` on its own with a relative path, such as `rm -rf build`, it shows the folder the command runs in
* Improved the prompt after auto mode blocks a command: it shows Claude's description of the command, and comes up only when auto mode gives a reason for the block
* Improved workflows: in cloud and Remote Control sessions they can continue by themselves after a restart, and a resumed one no longer reruns agents that had finished out of order
* Improved auto-compact on Bedrock, Vertex and Foundry, and with telemetry off: it no longer starts too late with code or non-English text, and Claude reads messages sent during it right after
* Improved `claude --resume` in sessions that you used in the desktop app: the app's notes to Claude are now one line, not shown as your own message
* Improved CPU usage during a turn, most of all with many permission rules
* Improved the `/claude-api` skill: guides for Managed Agents in C# and for batches and files in Ruby and Rust, and code that fits the current Anthropic SDKs and uses their built-in helpers
* \[Claude Code on the web] Improved scheduled task notifications: you can now also be told when a run starts but then fails (usage limits aside), usually once until a run works again

**90 bug fixes**

* Fixed an invalid managed `sandbox` value, such as `false`, turning the sandbox on and blocking all sites on macOS (regression in 2.1.352)
* Fixed a plugin's settings, secrets and data being deleted before managed `pluginRedirects` could move the plugin, when its old marketplace stopped listing it and `forceRemoveDeletedPlugins` was on
* Fixed subagents starting in an empty folder after the folder Claude Code was started in is renamed or removed (regression in 2.1.348)
* Fixed `--teleport` refusing to switch to a cloud session's branch after a push from elsewhere, such as GitHub's Update branch: it now takes the session's own last commit (regression in 2.1.348)
* Fixed `find` commands in the Bash tool that use both `-prune` and `-delete` deleting files in the pruned folder (macOS and Linux); such commands are now refused
* Fixed `/rewind` overwriting or deleting files that only the previous conversation edited, after `/resume` into a conversation with no checkpoints
* Fixed `/rewind` restoring the wrong text on macOS and Windows after resuming a compacted session without a restart, and, in resumed sessions, skipping files changed by a prompt you had taken back
* Fixed Claude overwriting your saved edits to a small file after you @-mentioned other lines of it, and to a Jupyter notebook that you saved while Claude was reading it
* Fixed `claude purge` deleting memory and other files shared with a similarly named project (it now leaves and lists them), and skipping some subfolders' sessions
* Fixed sandboxed commands losing the end of an HTTPS download when the server closes the connection first, as it does for Python's `urllib` (anthropics/claude-code#99650)
* Fixed a queued message, a background task's report or an active `/goal` restarting work you had stopped, on Bedrock, Vertex and Foundry, or with telemetry off
* Fixed background commands being stopped when the terminal is closed while a session is still moving to the background
* Fixed Claude missing finished background commands and agent results when you stop background agents with Ctrl+X Ctrl+K
* Fixed `claude -p` and the SDK returning an empty result when a reply switched to a fallback model partway through
* Fixed `structured_output` missing from `claude -p --output-format json --json-schema` when background work or another session's message started a later turn
* Fixed every later message in a conversation failing with an API error after Claude made a tool call with very deeply nested input
* Fixed every turn failing with a 400 error when the system prompt was only whitespace
* Fixed Claude writing made-up tool calls and test results when all tools are turned off with `--tools ""`
* Fixed Claude being told you refused every queued tool call when you said No to one, and, in the desktop app and VS Code, that you refused a running call when you denied another
* Fixed tool calls that Claude put after a short `sleep` or Playwright's `browser_wait_for` running before the wait ended, which could show Claude a stale page or file
* Fixed auto mode denying some actions because its safety check failed when it ran on Opus 5
* Fixed Claude not using an MCP web search or fetch tool in auto mode when settings deny the built-in `WebSearch` or `WebFetch`
* Fixed file reads and searches that Claude had lined up but not started still asking for approval after you switch to auto mode
* Fixed auto mode refusing a tool call once, so that Claude had to send it again, after a hook changed that call or an earlier one in the same reply
* Fixed permission prompts not showing why auto mode asked about a file, Chrome or a workflow
* Fixed `SubagentStop` hooks being unable to block a subagent that reports through `SubagentHandback` (up to `CLAUDE_CODE_STOP_HOOK_BLOCK_CAP` times); `last_assistant_message` now holds that report
* Fixed `FileChanged` hooks no longer firing for their `matcher` files after a Bash command ended in a folder outside the project
* Fixed attached images and files being dropped ahead of newer tool screenshots in long sessions on Bedrock, Vertex, Foundry and gateways, and Claude saying you never attached a dropped image or PDF
* Fixed idle compaction repeating after every pause, while freeing almost nothing, in sessions with many tools or large instruction files
* Fixed Claude Desktop's Code tab and cloud sessions saying nothing when automatic compaction keeps failing
* Fixed MCP tool calls failing with "transport dropped mid-call" or "connection closed" when only an HTTP server's notification stream had dropped, or while waiting for you to answer its question
* Fixed Claude Code not reconnecting to HTTP MCP servers that answer with errors such as "Invalid session ID" after a restart
* Fixed a case where an MCP tool call could run twice after an HTTP server rejected another request's credentials
* Fixed the debug log missing stderr from connected local (stdio) MCP servers
* Fixed MCP tool list changes being missed while a tool call started just after the server connected was running, and new tools disappearing when an older tool list arrived late
* Fixed Stop not ending an MCP tool call waiting for its server to restart, or, in cloud, SDK and Remote Control sessions, a Bash command still running after a message interrupted the turn
* Fixed marketplace and plugin installs and updates failing when git is set up for Git LFS but `git-lfs` is missing; installs now say when files came as LFS pointers
* Fixed holding Enter after `/plugin`, `/plugin enable`, `/plugin disable` or Uninstall accidentally installing plugins or turning the wrong one on or off
* Fixed `claude plugin install --config` saying only "already installed" after it saved new option values (anthropics/claude-code#102304)
* Fixed `claude plugin validate --strict` passing a `commands`, `outputStyles` or `workflows` file in `plugin.json` that never loads because of its extension (anthropics/claude-code#114158)
* Fixed sometimes being signed out after pressing Ctrl+C at startup, or holding it to quit on macOS, while Claude Code was renewing your login
* Fixed the saved login not being picked up at startup on macOS when `CLAUDE_CONFIG_DIR` is set in your own settings
* Fixed Claude Code staying on the Team plan until the next `/login` after an organization moved to Enterprise
* Fixed organization policy and managed settings not loading behind proxies that reset connections sent with `Proxy-Connection: close` or without ALPN
* Fixed Bash commands never running where a login file such as `~/.bash_profile` starts another shell with `exec`, and `module load` and `spack load` failing with "command not found" errors
* Fixed every Bash command in the desktop app's Code tab waiting again for slow login files such as `~/.zprofile`
* Fixed Grep and Glob answering "No files found" when the session's folder, or a network or WSL folder given as `path`, doesn't exist
* Fixed web searches failing when Claude wrote an allowed or blocked site as a URL or with a leading wildcard, such as `*.example.com`
* Fixed WebFetch not saying that it had switched an `http://` address to HTTPS when the site refused the connection (anthropics/claude-code#100990)
* Fixed `@` finding no files after running `/clear` while a large repository was being indexed, or when a folder in the project's `.claude` gives an I/O error
* Fixed background sessions being unable to edit files in a git repository with no commits; they now edit the folder directly until the first commit
* Fixed `ultrathink` being ignored when the prompt starts with a file path
* Fixed `claude install` reporting success when interrupted with Ctrl+C (it now exits with code 130), and `claude doctor` reporting search as OK when the bundled ripgrep fails
* Fixed Claude missing cloud scheduled tasks past the first 20 when listing them
* Fixed `/run-skill-generator` missing an app's existing run skill when started from the root of a monorepo (anthropics/claude-code#81842)
* Fixed the "bash output unavailable" notice blaming another Claude Code process for every failed read (anthropics/claude-code#89161)
* Fixed a subagent with `memory` and `isolation: worktree` leaving an empty memory folder in the parent session's directory (anthropics/claude-code#103308)
* Fixed the sandbox's network prompt going missing after a queued command or message, or a teammate's report, including when several sites were blocked
* Fixed a fullscreen crash when clicking the blocked command, resizing the window or opening a background session while a sandbox prompt was showing
* Fixed `claude agents` cutting long questions to one line, and a background session's second question disappearing after the first was answered
* Fixed instructions meant for Claude showing in the output of commands whose network access the sandbox blocked, and, in the Claude apps, in place of a nested subagent's report
* Fixed washed-out colors in WSL sessions started from Windows Terminal (anthropics/claude-code#96982)
* Fixed links such as `http://localhost:3000` breaking when Chinese, Japanese or Korean text follows the port, and non-English text that Claude copied with `pbcopy` in Claude Desktop pasting garbled
* Fixed vim mode treating a Latin word and the Japanese, Chinese or Korean text next to it as one word (anthropics/claude-code#103206)
* Fixed `/diff` counting an extra blank line for each file Claude created (anthropics/claude-code#93710), and cutting long repository names in its tabs so that they looked the same
* Fixed fullscreen mode scrolling on mouse moves in urxvt after the wheel was turned (anthropics/claude-code#110876), and a blank row under full-width tool summaries (anthropics/claude-code#105395)
* Fixed `/stats` bullets not matching the chart's colors (anthropics/claude-code#85473), and inline code in replies ignoring a custom theme's `permission` color (anthropics/claude-code#73837)
* Fixed VoiceOver skipping some short replies in screen reader mode in macOS Terminal
* Fixed VoiceOver reading only part of the first `/` or `@` suggestion you arrow to in screen reader mode in macOS Terminal
* Fixed VoiceOver not saying the new permission mode in screen reader mode in macOS Terminal, after Shift+Tab or approving a plan or all edits
* Fixed NVDA skipping parts of yes/no questions in screen reader mode on Windows
* Agent teams: Fixed `TaskUpdate` not warning when an agent claims a task that is still blocked (anthropics/claude-code#101029)
* Mods: Fixed a theme set with `$.config.set` not applying until restart, and not showing in the next `$.config.list()` (anthropics/claude-code#102379)
* Mods: Fixed `$.mcp.call` losing `structuredContent`, `_meta` and long results when no hook may redact them (anthropics/claude-code#115958)
* Remote Control: Fixed `/usage`, `/goal`, `/rename` and other commands sent to a terminal session while Claude is working showing their answer only after the turn ended
* Remote Control: Fixed replies appearing only once finished, not as Claude writes them, when telemetry is off (`DISABLE_TELEMETRY` or `DO_NOT_TRACK`)
* Remote Control: Fixed a prompt for a blocked site or command not reaching your other devices when Remote Control connected after it appeared, or staying there after you quit and resumed the session
* Windows: Fixed most cases of scripts failing to move files right after you stopped a command in a slow Git repository (regression in 2.1.348)
* Self-hosted runner: Fixed auto mode sessions moving to an older model behind a gateway that answers their safety check with a 403 (regression in 2.1.352)
* \[VSCode] Fixed an open window starting your MCP servers and running SessionStart hooks as often as once a minute after your login expired
* \[VSCode] Fixed Claude on models before Opus 4.8 sometimes repeating an edit because of an editor error that the edit had already fixed (regression in 2.1.337)
* \[VSCode] Fixed a rejected change in a proposed edit being written to the file when the rest was accepted right after, while the editor was busy
* \[VSCode] Fixed a proposed diff appearing to undo the edit you had just accepted over a slow remote connection, and the permission prompt staying open after you accepted each change with its checkmark
* \[VSCode] Fixed Claude trying again to delete a file that you had taken out of an `rm` command in the permission prompt
* \[VSCode] Fixed Claude not knowing that a file it reads has unsaved changes when they could not be saved or Autosave is off
* \[VSCode] Fixed Manual sessions reopening in another mode during planning or when they hold only slash commands, and quick Shift+Tab presses changing the mode that new sessions start in
* \[VSCode] Fixed selected lines you had removed from the message box coming back after a reload, and a prompt Claude had already received coming back when a hook blocked another one
* \[VSCode] Fixed dictation asking you to sign in after you signed in from another tab or a terminal, and the sign-in screen staying up after you sign in to the same account again from a terminal
* \[VSCode] Fixed the new look ignoring `foreground` and `textPreformat.foreground` from your `workbench.colorCustomizations` (anthropics/claude-code#118110)
* \[Claude Code on the web] Fixed an automatic check often telling Claude to commit and push while it waited for a subagent that was still working

**2.1.352**

December 17, 2026

**Added**

* Added `/code-review --stack` to review a branch and those it is stacked on in one run, with findings grouped by branch. With `--comment`, each finding goes to its own branch's pull request
* Added support in settings files for deny and ask rules on one parameter of an MCP tool, such as `mcp__github__create_pull_request(repo:acme*)`
* Added `pluginRedirects` managed setting: organizations can move users from a plugin to a vetted copy in a marketplace they manage, keeping its enabled state and non-secret options
* Added tabs to `/diff` for your session's repositories, such as one added with `/add-dir`, and `/diff` support for sessions started in a folder that holds several repositories
* Added `sandbox.network.allowLocalPorts` to let sandboxed commands on macOS connect to specific localhost ports
* Added fast mode (`/fast`) on Claude Models on Google Cloud (Anthropic managed), except in Claude Desktop, for Opus 5.5 and the newest Fable; it falls back to standard speed if refused
* Added `OTEL_LOG_TOOL_NAMES` to log MCP, skill and plugin names, without tool inputs, in OpenTelemetry's tool, `skill_activated` and `plugin_loaded` events
* Added Rust to the `/claude-api` skill: in Rust projects, Claude now uses the Anthropic SDK for Rust instead of suggesting cURL
* Added a warning at startup when `CLAUDE_CONFIG_DIR` starts with `~`: it isn't expanded, so each project gets its own config folder
* Added warnings to `/doctor` and `claude doctor` when macOS's file-watching service uses too much memory or your shell is slow to start even without its startup files
* Self-hosted runner: Added log warnings for a broken `managed-mcp.json`, invalid managed settings, `mcpServers` in `settings.json` (ignored there), and a host's MCP server that fails or needs a sign-in
* \[VSCode] Added a warning in the last 3 days before your sign-in expires, with a link to sign in again
* \[Claude Code on the web] Added a warning when the GitHub repository you pick for a cloud session is one your GitHub account may not be able to access or push to
* \[Claude Code on the web] Added a "Skip for now" button to the GitHub step of cloud session setup for some Team and Enterprise members, who before couldn't continue without connecting GitHub
* \[Claude Tag] Added effort control in Slack: mention Claude with `!effort` and a level, such as `!effort xhigh`, to set how hard it works in that thread
* \[Claude Tag] Added path patterns to allowed domains in access bundles, so admins can allow only some paths on a domain

**Changed**

* Updated Claude apps gateway defaults: to stay on an older Opus or Sonnet, set `ANTHROPIC_DEFAULT_OPUS_MODEL` or `ANTHROPIC_DEFAULT_SONNET_MODEL`
* Changed `/code-review` in `claude -p` and VS Code, on Opus 5.5 and Fable below max effort, to look for missed bugs and hide minor findings; `--include-nits` or `--include-pre-existing` shows them
* Changed auto mode to block a recursive delete that its safety check flags even if an ask rule covers it, where you can allow a blocked command; the rule's prompt opens once you allow a retry
* Changed fullscreen scroll acceleration to be off by default in Terminal.app, Ghostty and Rex; set `wheelScrollAccelerationEnabled` to `true` to turn it back on
* Changed commands over a minute old to move to the background when a subagent has a message, on Bedrock, Vertex and Foundry, or with telemetry off (not in `claude -p` or on self-hosted runners)
* Changed `PostToolUse` hooks to see an empty success, with no output, for a command moved this way; `CLAUDE_CODE_DISABLE_BACKGROUND_TASKS=1` avoids this but turns off all background tasks
* Changed Pro, Max and Ultra sessions with custom certificate or TLS settings: some model requests now use paths under `/v1/messages/`. Proxy rules should match the `/v1/messages` prefix
* Changed soon (January 5, 2027 or later): all paid subscriptions behind a proxy or custom CA will send some requests to paths under `/v1/messages/`. Proxy rules should match the `/v1/messages` prefix
* Changed subscriptions to events from MCP servers to no longer end after 30 minutes in Remote Control, VS Code and Claude Desktop sessions
* Changed the folder trust question in `claude remote-control` and `claude ultrareview` to a menu that starts on No
* Changed `claude plugin list --json` to show `${user_config.*}` placeholders for a plugin's `.mcpb` or `.dxt` server, as it does for other plugin servers
* Changed the Artifact tool to publish pages and files of up to 32 MiB, up from 23 MiB
* Changed auto-compact in Claude Desktop's Claude tab on third-party providers to a 500K window on Sonnet 5.5 and Haiku 5.5 (was 1M); admins can set `autoCompactWindow` to change it
* Removed the experimental `CLAUDE_CODE_ENABLE_XAA` sign-in for MCP servers (`claude mcp xaa`, `--xaa`, `oauth.xaa`, `xaaIdp`); these servers now use normal OAuth sign-in in `/mcp`
* Self-hosted runner: Changed (breaking) log text, so update your alerts. `may be severed` and `NOT reaching the child` are gone; look for `WARNING` lines with `NOT delivered` or `never acked`
* Self-hosted runner: Changed (breaking) `EnterWorktree`, with workspace trust, to refuse a submodule or a repository the session didn't start with; use `cd`, or add `--add-dir <path>` in your wrapper
* \[Claude Code on the web] Changed scheduled tasks whose model your organization turned off: a Sonnet task, for example, now usually runs on the newest allowed Sonnet instead of switching to Opus

**6 improvements**

* Improved reliability on recent macOS versions, where pasting text into the terminal could make the system end a session
* Improved `/model` behind a Claude apps gateway: it now shows the Opus, Sonnet and Haiku versions that the gateway offers
* Improved `/mcp` to list a project's `.mcp.json` servers that are pending approval or were rejected, with what to do about each
* Improved auto mode on Bedrock, Vertex, Foundry and gateways: the safety check of a subagent's actions now reads your recent messages
* Improved Node's `fetch` and `https` in the macOS and Linux sandbox: when they can't reach an allowed host, Claude is told to retry with `NODE_USE_ENV_PROXY=1`, which sandbox auto-allow now accepts
* Windows: Improved Grep and Glob speed by reusing one search process, including on Bedrock, Vertex and Foundry; to opt out, set `USE_BUILTIN_RIPGREP=0` with `rg` on `PATH`

**73 bug fixes**

* Fixed Claude in Chrome replacing a page you were filling in more often than before when you asked for another website after `/compact` (regression in 2.1.349)
* Fixed git commands asking every time below a home folder that is a git repository: the prompt now names a command that lets you trust that repository and end the questions (regression in 2.1.349)
* Fixed `builtin: not found` lines in Bash output when `CLAUDE_CODE_SHELL` is a wrapper script that starts a plain `sh` (regression in 2.1.348)
* Fixed Bash commands that set a shell variable, such as `X=1; ls`, briefly asking for permission (or being refused with `-p`) early in a session (regression in 2.1.333)
* Fixed npm updates replacing a working Claude Code with one that doesn't start when the download was cut off
* Fixed headless, SDK and cloud sessions losing their earlier conversation on resume, for example after an empty message or a background job's report
* Fixed a message being lost when you sent it after `/clear` while Claude was working
* Fixed Claude being told that a command or edit was rejected when you pressed Esc after it had started, which could make it do the work twice
* Fixed workflow agents starting over from the beginning after a usage limit reset, or when you resumed the workflow; they can now continue from where they stopped
* Fixed `claude -p` results holding only the last part of Claude's answer, or nothing when the reply ends in thinking (anthropics/claude-code#117290, anthropics/claude-code#117229)
* Fixed removing a worktree deleting the files of a disk or folder mounted inside it (Linux and WSL)
* Fixed `claude purge` deleting the sessions of another project with a similar path, such as `my_app` when purging `my-app`; any memory that the two share is still deleted
* Fixed moving a session to the background, with `←`, `/background` or the exit dialog, losing a conversation that was never saved to disk; the session now stays open and says why
* Fixed a background copy made with `claude --bg --resume <id>` losing its conversation when restarted before its first turn
* Fixed one very long message making every later message fail with "Prompt is too long" on Bedrock, Vertex, Foundry and gateways, and with telemetry off
* Fixed very long sessions' transcripts growing by gigabytes, and resuming slowly, because every compaction saved another list of all tool calls
* Fixed Claude Desktop sessions overwriting the signed-in account in `~/.claude.json`, which could switch a terminal or VS Code session on the same machine to another account or organization
* Fixed being signed out when another program starts Claude Code and stops it right after its first answer, while your login is being renewed
* Fixed skills synced from claude.ai failing with "Unknown skill" after another session renewed the login, and synced plugins disappearing on a computer signed in to two accounts or organizations
* Fixed claude.ai connectors still showing as needing authentication in new sessions after you signed in to them again on claude.ai
* Fixed an expired claude.ai login showing "This session belongs to another account" when a Console key or `ant auth login` profile is also saved
* Fixed an ended subscription being reported as "Your organization has disabled Claude subscription access", or by `/model` as a raw "OAuth authentication is currently not allowed" error
* Fixed some subscription logins showing as "Claude API", and messages blaming your organization for a spend limit or a usage credits setting that is your own
* Fixed Claude apps gateway sessions defaulting to Opus 4.7 and Sonnet 4.6 instead of the newest Opus and Sonnet that the gateway offers
* Fixed the Default, `opus` and `sonnet` models failing every turn when an `ANTHROPIC_BASE_URL` gateway refuses the newest model; turns now move to the previous one
* Fixed `claude --agent` failing on the Claude API, Bedrock, Vertex and Foundry when the agent's `model: opus` (or another family) isn't available; it now steps down to an older model
* Fixed tool calls failing with a missing parameter behind gateways that send a call's whole input at once instead of in pieces (anthropics/claude-code#117301)
* Fixed `CLAUDE_CODE_EXTRA_BODY` failing all prompts when it turns thinking off on a model that allows it, and WebFetch and prompt hooks on one that refuses its `thinking` (anthropics/claude-code#99832)
* Fixed background subagents in the desktop app, VS Code, `claude -p` and the SDK not resuming, after their command or Monitor finished, until the main conversation's first turn ended
* Fixed a subagent refusing to continue after Claude stopped it, because it was told you had rejected its command
* Fixed programs started by a stopped subagent staying alive, and a subagent's result getting lost after another agent messaged it, on Bedrock, Vertex and Foundry, or with telemetry off
* Fixed a stopped teammate still running its queued tool calls
* Fixed sessions still showing as needing input after you answered Claude's question while a background agent was running
* Fixed cloud sessions starting a turn by themselves right after you press Stop because a notification was waiting; it is now read after your next turn
* Fixed Remote Control messages going unanswered while the `/remote-control` dialog was open, and file links in Claude's replies not opening over Remote Control after Claude changed into a subfolder
* Fixed wake-ups that Claude schedules for itself often running as a `/loop` that nobody started
* Fixed `/goal` running past a turn limit such as "or stop after 20 turns", or stopping short of it
* Fixed plan mode asking you to approve a blank plan when Claude hadn't saved the plan to its file, and losing a picture pasted into the approval prompt when you approved the plan
* Fixed a plan approved with "clear context" starting without Claude being told its working directory, model, tools, agents and skills
* Fixed the first turn after `/goal`, a `!` command or an MCP prompt starting without plan mode's instructions
* Fixed `/compact` and auto-compaction erasing the messages on screen in the classic renderer; they now stay in scrollback, except in screen reader mode
* Fixed the spinner and elapsed time freezing in fullscreen on macOS and Linux after a file edit or after scrolling away and back
* Fixed the `/` menu closing when typing a command or skill name with accented, Japanese, Chinese, Korean or Cyrillic letters
* Fixed letters going missing after some emoji, and background sessions redrawing the whole pane at every small change, in tmux 3.7
* Fixed an unknown-command error repeating in a loop after `source ~/.zshrc` or `source ~/.bashrc` when mise is set up
* Fixed Grep on macOS repeating a finished search, and sometimes losing its matches, when a file in the folder is stored only online
* Fixed built-in tool calls being refused when a `PreToolUse` hook in managed settings returned `updatedInput` with a field the tool doesn't have
* Fixed plugins enabled by server-managed settings loading without their MCP servers, skills or agents in VS Code and the desktop app when those settings weren't cached
* Fixed server-managed `autoCompactWindow` being ignored in sessions that start without cached managed settings; running sessions now also follow changes to a managed window
* Fixed `/reload-plugins` not restarting a plugin's local MCP server that had failed to start, and mouse clicks not moving the cursor in a plugin's input field (anthropics/claude-code#116701)
* Fixed `/sandbox exclude` being refused when `--settings` turns the sandbox on (anthropics/claude-code#98592), and `claude doctor` printing nothing when a macOS sandbox blocks the Keychain
* Fixed Claude repeating a connector's action, such as sending an email, when a new message from you cut it off
* Fixed Claude still saving memories in a conversation resumed with auto-memory turned off by `CLAUDE_CODE_DISABLE_AUTO_MEMORY` or `--safe-mode`
* Fixed Claude not seeing why a command was flagged after you answer No to a dangerous `rm`, or to auto mode's prompt after repeated blocks, on Opus 5.5 and later models
* Fixed `claude -p --input-format stream-json` failing with "This model does not support assistant message prefill" when a user message with empty `content` followed a reply
* Fixed `claude setup-token` printing its token with a line break in narrow terminals, which made a copied token fail to sign in
* Windows: Fixed conversation history losing messages when antivirus, backup or sync software briefly locked the transcript file
* Windows: Fixed programs such as `tail`, `grep` and dev servers running on after a Monitor or `npm run` was stopped
* Windows: Fixed Glob and Grep finding nothing for a pattern such as `src/*.ts` when searching a folder below the working directory
* Windows: Fixed rows shifting one column further left on each line after opening a background session, until the window was resized
* \[VSCode] Fixed "string not found" after changing a proposed edit of text with direction marks, such as Hebrew or Arabic (regression in 2.1.349)
* \[VSCode] Fixed a session leaving Manual mode when reloaded or reopened after another mode was picked in a different session
* \[VSCode] Fixed code typed into a leftover tab of a proposed edit, such as one opened from Search, being lost when you saved it; that tab is now read-only
* \[VSCode] Fixed a proposed edit being rejected and your own changes to it lost when you clicked Claude Code's terminal tab, then closed the diff tab and chose Save
* \[VSCode] Fixed some prompts being lost when the window reloaded while Claude Code was starting, and the "stopped responding" notice hiding unsent text
* \[VSCode] Fixed a chat that stopped at the usage limit starting a turn by itself after the window reloaded
* \[VSCode] Fixed chats failing to start with "toUpperCase is not a function" when certain other extensions are installed (anthropics/claude-code#116393)
* \[VSCode] Fixed a false "Diffs didn't load" warning, and a false plugin warning on tool calls, after a remote window was minimized
* \[Claude Code on the web] Fixed editing a message, Rewind and side chats often failing in cloud sessions that had stopped while idle; they now usually start the session again
* \[Claude Code on the web] Fixed some cloud sessions starting with repositories missing when the first clone was interrupted; the session now usually clones them again
* \[Claude Code on the web] Fixed an MCP server's form, which asks for your input, disappearing when you reload a cloud session's page, or not showing if you open the session while it waits
* \[Claude Code on the web] Fixed some cloud sessions looking idle in the sidebar while Claude waited for a build or test run it had started in the background
* \[Code Review] Fixed some new pull requests never getting a review when Claude didn't receive the notice that they opened; a label, reviewer or edit soon after can now start one

**2.1.351**

December 16, 2026

* Bug fixes and reliability improvements

**2.1.350**

December 16, 2026

* Bug fixes and reliability improvements

**2.1.349**

December 16, 2026

**Added**

* Added subscribing to events from MCP servers (opt-in beta on Pro, Max and Ultra). See [https://code.claude.com/docs/en/mcp](https://code.claude.com/docs/en/mcp), and share feedback at [https://github.com/anthropics/claude-code/issues](https://github.com/anthropics/claude-code/issues)
* Added Claude Platform, a built-in plugin that searches the Claude API docs as you build, on Pro, Max and Ultra in interactive terminal sessions; turn it off in `/plugin`
* Added a sign-in prompt when an MCP server or a claude.ai connector asks for authentication during a tool call
* Added `CLAUDE_CODE_WEB_SEARCH_MODEL` to choose the model that runs web searches and summarizes the results
* \[VSCode] Added a `full` option to the `claudeCode.transcriptWidth` setting, which lets the chat fill the panel in the new look
* \[VSCode] Added a one-time notice when `~/.claude/CLAUDE.md` no longer loads because `CLAUDE_CONFIG_DIR` is set

**Changed**

* Changed the sandbox's network prompt: a command to a site you haven't allowed now fails at once; a card asks after the turn. `Ctrl+X O` allows it this session, `Ctrl+X Y` always, and Claude retries
* Changed the default limit on subagents running at once in a session from 20 to 64, or 32 with 4 GB of memory or less; set `CLAUDE_CODE_MAX_CONCURRENT_SUBAGENTS` to choose another
* Changed commands with a long `sleep` to run instead of being blocked, now on every provider; they move to the background at their timeout, or when you send a message
* Changed `PostToolUse` hooks to get little or no output from a command with `sleep` that moves to the background; `CLAUDE_CODE_DISABLE_BACKGROUND_TASKS=1` avoids this but turns off all background tasks
* Changed interactive sessions to stop loading uninstalled plugins from a project's `enabledPlugins` when its `extraKnownMarketplaces` are set up. Install them, or run `/reload-plugins`
* Changed startup to stop downloading a plugin from your own `enabledPlugins` when only the project declares its marketplace or the project sets custom environment variables; run `claude plugin install`
* Changed sandboxed sessions on macOS and Linux to run shell startup files in an empty folder: project-only aliases and functions don't load, nor variables in Claude Desktop (set `env` in settings)
* Changed sandboxed sessions to ask before a Bash command that sets a variable runs outside the sandbox, or refuse it in `claude -p`, if your shell reads a startup file like `.zshenv` for every command
* Changed sandbox paths that end in a space on macOS, Linux and WSL: `allowRead` and `allowWrite` open only that exact name, so remove stray spaces from them
* Changed prompt suggestions in cloud sessions, the desktop app and VS Code to appear less often after 8 turns in a row started by background tasks, saving usage until you're back
* Changed `/design-sync` to publish only to Design System artifacts, now that standalone Claude Design has closed
* Changed Claude's `git status`, `diff` and `log` to ask first, except in auto mode, where you trust only a folder inside the repository; trust its top folder, or use `--add-dir ~` if it's your home
* Windows: Changed auto mode to assume you have uncommitted work when `git` comes from Cygwin or MSYS2. To let it check, put Git for Windows first on `PATH`
* Removed `/design-login`, `/design consent` and `/design revoke`, now that standalone Claude Design has closed
* Self-hosted runner: Changed (breaking) sessions without workspace trust to ignore a repository's agent named like a built-in one, such as `Explore`, along with its tool and turn limits; rename it
* Self-hosted runner: Changed `--release-idle-session-min` to also release a session that waits at a nested subagent's permission prompt; save uncommitted changes in a `post-session` hook
* \[VSCode] Changed Claude in Chrome, when it's enabled by default, to follow the session's permission mode: auto and bypass mode no longer ask before browser actions
* \[VSCode] Changed the plan tab to follow the `claudeCode.transcriptWidth` setting in the new look, so plans can be wider than before

**5 improvements**

* Improved auto mode, when connected to Anthropic directly, to also ask you about a command it blocked in a subagent, once the subagent has finished
* Improved cloud, `-p` and Agent SDK sessions: when a background command reaches its two-hour limit, Claude can now keep waiting for a long job, or resume it
* Improved background commands that are stopped because memory runs low: Claude can now restart one to keep waiting for something or to resume a job
* Windows: Improved how fast Claude Code starts after the computer restarts (x64)
* \[VSCode] Improved Autosave to also save a file before Claude reads it with simple shell commands such as `cat` or `head`, and before some `sed` edits

**58 bug fixes**

* Fixed Bash commands over 10,000 characters being blocked or asked about because a quoted heredoc, such as a commit message, mentions a command in your `deny` or `ask` rules (regression in 2.1.347)
* Fixed messages failing on Amazon Bedrock and Google Cloud's Agent Platform when no Opus model was available and `deniedModels` blocked Sonnet (regression in 2.1.348)
* Fixed `$PWD` in double-quoted shell aliases expanding to `/` with the sandbox on (macOS and Linux). It's now an empty folder; for the current folder, use single quotes (regression in 2.1.348)
* Fixed auto mode and plan mode asking about ordinary shell commands when `permissions.blockReadsOutsideWorkingDirectories` is on. Auto mode's classifier now decides; `Read` still refuses outside files
* Fixed a resumed session sometimes running a command or edit again after Claude Code was killed or crashed in the middle of a reply: Claude is now told that it may have run already
* Fixed Claude Code turning written unicode escapes such as `\u00e9` into characters in files, edits and commands
* Fixed Claude replacing a long conversation with a summary on your return after you had turned idle compaction off (anthropics/claude-code#108089)
* Fixed Claude overwriting an edit that you had saved in a small file when you @-mentioned other lines of that file, in a resumed session or after a formatter hook ran
* Fixed sessions forked in VS Code or with the Agent SDK's `forkSession()` losing earlier messages after a very long message
* Fixed lines missing on screen outside fullscreen when a reply was retried after an API error, or arrived while `Ctrl+O` or a tall panel such as `/status` was open
* Fixed text typed while the rewind menu is open getting lost or moving the menu's selection: it now closes the menu and goes into the prompt
* Fixed several lines pasted into an answer to Claude's question showing as one line with `�` between them
* Fixed the IDE's open file or selected lines disappearing from the prompt when MCP servers reloaded in the background
* Fixed Claude sometimes applying a queued request to a file that you opened in the IDE after sending the request
* Fixed Claude sometimes ignoring a request typed right after a pasted email that ends in a quoted line, in the desktop app and VS Code (regression in 2.1.347)
* Fixed Ctrl+C at an idle prompt stopping background agents for good: Claude can now resume them when you ask, also after `claude --resume`
* Fixed subagents losing a very large starting prompt to auto-compaction, and a `/login` to another account resetting a 400K auto-compact window to 1M
* Fixed subagents being unable to stop the background agents they started
* Fixed subagents mixing up facts between web pages that they fetched at the same time
* Fixed cloud session restarts leaving background agents stopped if you had written to Claude since they started, and making nested agents and forked skills start over
* Fixed a skill with `context: fork` sometimes returning "Skill execution completed" or "Command completed" instead of its last text in `-p`, SDK, VS Code, desktop app and cloud sessions
* Fixed skills and agents not loading from trusted folders listed in `permissions.additionalDirectories` in `.claude/settings.local.json`
* Fixed `--fork-session` copies working on the original session's `/goal` while the original is still open; the goal now stays with the original, and you can set one in the copy
* Fixed an MCP server losing all its tools when one tool is malformed, on Bedrock, Vertex and Foundry, with API keys, and with servers on the newest MCP protocol
* Fixed MCP sign-in not asking for the scope that the server names, which could give a token that the server then refused
* Fixed a plugin's `.mcpb` or `.dxt` MCP server failing to start when its manifest leaves out `args`
* Fixed `claude plugin test` losing the end of a long report, which could hide the totals or show passing tests as failed (anthropics/claude-code#103055, anthropics/claude-code#109252)
* Fixed `claude plugin validate` not warning about marketplace entries whose `hooks` is a file path or array, which never load
* Fixed sandboxed Monitor tool commands always asking for permission when `sandbox.autoAllowBashIfSandboxed` is on. They now follow Bash's permission rules, and can still ask in a few cases
* Fixed `-p` and SDK sessions losing a tool call when a `PreToolUse` hook deferred several in one response; the first stays deferred, and Claude is told to retry the others
* Fixed `claude -p --resume` running a tool call that a hook had deferred but giving Claude an error instead of its result, when the same reply had made other tool calls
* Fixed `/web-setup` uploading an expiring GitHub CLI token that cloud sessions can't renew. It now opens the web page for connecting GitHub instead
* Fixed a scheduled task's cloud run being shown as failed after you cancelled it
* Fixed Team and Enterprise members with a payment past due, an ended plan or no Claude Code seat being told that their organization had disabled Claude Code
* Fixed `/code-review` saying nothing about a mistyped flag such as `--fixx`; it now names the flag and lists the valid ones
* Fixed background sessions and agent view suggesting a restart that doesn't apply an update; they now name the `claude respawn` command that does
* Fixed OpenTelemetry `api_request` events missing for stopped and retried replies, billed auto mode checks, background requests and startup checks; `request_status` marks a reply that ended early
* Fixed `cost_usd` on an OpenTelemetry `api_request` event including earlier tries; each try now has its own event, so add up every event for a total
* Fixed OpenTelemetry metrics leaving out background requests and replies cut off at a Claude apps gateway, and `llm_request` spans leaving out the tokens of retried, failed and stopped replies
* Fixed some Claude Desktop sessions sending telemetry without the `OTEL_RESOURCE_ATTRIBUTES` from managed settings
* macOS: Fixed a repeated permission dialog about `rm` on managed Macs that block programs in the home folder (regression in 2.1.347)
* macOS: Fixed a MacBook with its lid closed sending the same long request again at each short wake, which used up usage overnight and then failed the turn
* Linux: Fixed dev servers and other programs stopping with "No space left on device" because Claude Code had used up the system's file watches
* Linux: Fixed `pgrep -f X` loops never ending, and `kill $(pgrep -f X)` ending Claude Code, in `claude -p "Run X"`, on systems whose `pgrep` has `--ignore-ancestors`
* Remote Control: Fixed slash commands sent from the web or mobile app while Claude is working being read as plain text instead of running when the turn ends
* \[VSCode] Fixed text pasted after a click in the chat being lost behind a permission prompt, where pressing Enter then approved the request
* \[VSCode] Fixed a side bar chat without Remote Control coming back blank, and its task stopping, when the window reloaded or extensions restarted over 10 minutes into a task that Claude was working on
* \[VSCode] Fixed a session not being reopened, and losing its draft, after its tab or side bar was hidden while it loaded
* \[VSCode] Fixed a subagent's work being lost when you answer No to its permission request
* \[VSCode] Fixed the sign-in page coming back at every message after an Anthropic Console sign-in with several chats open in the side bar
* \[VSCode] Fixed the sign-in screen sometimes opening no browser after your sign-in was revoked, when your company requires a specific organization
* \[VSCode] Fixed claude.ai connectors missing from the session you sign in from
* \[VSCode] Fixed the MCP servers dialog giving no reason when a server didn't load because of a mistake in its config, such as a missing `type` or invalid JSON in `.mcp.json`
* \[VSCode] Fixed the first skill or command added to a project or home folder missing from the slash menu of new side bar sessions
* \[VSCode] Fixed the @-mention list hiding nested folders such as `src/lib` when only the top-level `lib` is excluded, and ignoring a folder's own `files.exclude` in multi-root workspaces
* \[VSCode] Fixed extra tabs and duplicate copies when you click a cloud session again while it loads or after it failed to open
* \[VSCode] Fixed the Plugins dialog offering no Install button for a plugin that is installed only for another project
* \[Claude Code on the web] Fixed Claude missing the end of a failed command's output when the command printed more than 30 KB

**2.1.348**

December 15, 2026

**Added**

* Added `attachments` to the input of `UserPromptSubmit` hooks: the images and documents sent with the prompt, with a file path for each image
* Added keys to select text and open links in fullscreen mode: `Shift+Left` at an empty prompt shows a cursor to select from, and `Ctrl+]` opens the link under it
* Added `CLAUDE_CODE_RESTORE_CONFIG_FROM_BACKUP`: with it set, `claude -p` restores a damaged `~/.claude.json` from its newest good backup instead of exiting
* Added a warning on stderr when `claude -p` continues although a managed hook couldn't run, timed out or returned invalid JSON (on Windows, only with text output in a terminal)
* Added a note field to permission prompts in screen reader mode. Select an option, then press Tab
* Windows: Added a check that refuses an `rm` of your home folder typed directly in a Git Bash command, though not one in a script, `bash -c` or PowerShell
* Self-hosted runner: Added orchestrator metrics that show when every `spawn-runner` hook slot is busy, and failures that could not be reported to Anthropic
* \[VSCode] Added files that Claude changes with Bash commands in auto or bypass permissions mode to Review Session Changes (Git repositories only)
* \[Claude Code on the web] Added a Copy conversation button to some cloud and Remote Control sessions, offered when copying a long one misses some messages
* \[Claude Code on the web] Added `/memory` to some cloud sessions, where it shows the `CLAUDE.md` files that the session loaded

**Changed**

* Changed `/code-review` in the terminal and cloud, on Opus 5.5 and Fable below max effort, to look for missed bugs and hide minor findings; `--include-nits` or `--include-pre-existing` shows them
* Changed auto memory so that `MEMORY.md` is no longer presented to Claude as instructions it must follow exactly; put strict rules in `CLAUDE.md`
* Changed VS Code and `claude -p` to stop before a Claude plan's chat continues on a Console API key. To go on, use `/fork` in VS Code, or `--fork-session` or `--allow-account-switch` with `claude -p`
* Changed OpenTelemetry cost, token and API request data, when you're signed in to Claude, to name third-party plugins and their skills; to keep those names out, set `OTEL_LOG_TOOL_DETAILS=0`
* Changed signing out in a container that mounts `.credentials.json` to also sign out the host and erase its saved plugin secrets
* Changed `claude -p` and piped runs: `!` shell lines in skills and commands that use piped arguments, beyond one plain word, are left for Claude to run; pass arguments you trust in the prompt instead
* Changed diff views in sandboxed, cloud and Remote Control sessions to show no content for files that the repository's own git filters change, such as notebooks under `nbstripout`
* Changed the Artifact tool to publish pages and files of up to 23 MiB, up from 16 MiB for pages and text files and 15 MiB for others
* Mods: Changed `ui.offer` to also fire before a prompt suggestion is generated, so that a mod can decline it; match `place: "toast"` to hear only toasts
* Self-hosted runner: Changed (breaking) `--nested-model-access` to work as in 2.1.346: no nested model access under server-managed settings or Anthropic-managed git
* Self-hosted runner: Changed (breaking) git reads without workspace trust to skip most of a clone's filters, not plain Git LFS: diffs can fail or show false edits. Partial clones may need a full fetch
* Self-hosted runner: Changed (breaking) those reads to fail on a symlinked `.git/index` or `.git/objects` entry, and to ask first for `git ls-remote`, after a prefix like `timeout` and on Windows
* Self-hosted runner: Changed (breaking) what those git reads need from your own `git` wrapper: it must allow `--exec-path`, `rev-parse` and `config`, and pass on `PATH` and `GIT_*` variables
* \[VSCode] Changed signing out to also turn off Remote Control in open chats; `/remote-control` turns it back on after you sign in
* \[VSCode] Changed the new look: your messages are bubbles on the right, with selected code, terminal output and browser tabs as chips inside them

**7 improvements**

* Improved the contrast of gray text, and of colored words in the light themes
* Improved the prompt after auto mode blocks a command: commands with pipes or `&&` can now be allowed for the session, not just once
* Improved `claude -p` and `dontAsk` mode: when a permission rule allows a program but not through `xargs`, Claude now runs the program directly instead of giving up
* Improved startup time of sessions with many plugin skills, most of all on slow disks
* Improved Remote Control and cloud sessions on desktop and web: they now show how far the branch is behind its base, and when its pull request has new commits to pull
* Windows: Improved Bash command speed on some slow PCs where Git Bash takes over 10 seconds to start; `ssh` there now needs an SSH agent for keys with a passphrase
* \[Claude Code on the web] Improved a self-hosted environment's admin details: they now point out sessions queued with no runner connected, or waiting to retry after a failed start

**72 bug fixes**

* Fixed some HTTP MCP servers losing their tools after a short network loss (regression in 2.1.347)
* Fixed every message failing on newer models behind a gateway or cloud proxy that refuses a new beta header with a 403 naming it (regression in 2.1.347)
* Fixed Claude restarting a background command, agent, monitor or MCP call that you had stopped, after the app restarts or you reopen the session
* Fixed the usage limit message repeating each time a background command, scheduled task, teammate or other notice woke Claude at the limit
* Fixed messages typed during `/compact` or a `!` command being sent as separate turns, one per message
* Fixed Claude removing passwords and codes from auto memory after you had asked it to remember them, in conversations started on 2.1.341 through 2.1.346
* Fixed auto mode blocking steps of a plan that you had just approved in the terminal, VS Code or Claude Desktop's Code tab
* Fixed auto mode refusing Claude's first edit to common project files, such as `package.json`, just because your `PreToolUse` or `PermissionRequest` hooks mention them (regression in 2.1.346)
* Fixed auto mode refusing some Bash commands that delete nothing as dangerous removals
* Fixed Claude waiting indefinitely when told to continue only after a background subagent completes
* Fixed auto mode behind a gateway sending a message up to 13 times when the gateway refuses it with an unexplained 400 or 422 later in a session (regression in 2.1.347)
* Fixed a slow commit or push being moved to the background when a subagent reported back, where a failing commit hook could erase Claude's next edits
* Fixed resumed sessions outside auto mode failing with a 400 at every message when a non-Claude model behind a gateway requires its earlier thinking (regression in 2.1.347)
* Fixed a session resumed right after a compaction overwriting its earlier file backups, so that rewinding code restored the wrong text
* Fixed rewinds in cloud and `claude remote-control` sessions: one to before a `/compact` came undone when the session restarted, and some were reported as done though the server hadn't saved them
* Fixed Claude being able to overwrite a notebook that it hadn't seen, or any file on older models, after you stopped it while it was reading that file
* Fixed Claude Code signing you out of the GitHub CLI (`gh` 2.103+) by stopping a `gh` call while it renewed your token; with `CLAUDE_CODE_SUBPROCESS_ENV_SCRUB` on Linux, also update to `gh` 2.104+
* Fixed a session rename or automatic title sometimes reverting to the old name, and background sessions being renamed after their first turn
* Fixed mouse movement interrupting Claude or typing text like `35;61;29M` into the prompt in fullscreen mode on a slow connection or busy container
* Fixed tall tables losing or repeating text in scrollback outside fullscreen when their column widths changed while streaming
* Fixed undo (`Ctrl+_`) removing typed text along with a paste, completion or history pick, and doing nothing after a dialog; it can now also restore a draft replaced by a recalled prompt that you sent
* Fixed a half-written prompt being lost when you pressed `↑` and then opened a dialog or `Ctrl+O`, and `↑` bringing back a stopped prompt without its image
* Fixed a stashed `!` or `/` command returning to the prompt by itself and running with the next line typed; it now waits for `Ctrl+S`
* Fixed a stray space being added to the prompt when a new line follows a pasted image (anthropics/claude-code#91929)
* Fixed plugin marketplace updates deleting your own unpushed changes in the marketplace's folder; they now go to `~/.claude/plugins/.trash` for a while
* Fixed automatic plugin updates replacing a working plugin with one whose npm packages couldn't be installed
* Fixed `git-subdir` plugins in private repositories failing to install on macOS when Apple's git keeps the HTTPS login in the keychain
* Fixed custom agents, commands, and output styles in `~/.claude` disappearing from a running session when reloading them took longer than 3 seconds
* Fixed "No transcript found for agent ID" when Claude messages an earlier subagent after `/branch` or after copying a session to another account
* Fixed some workflows failing immediately with the error "parallel() expects an array of functions, not promises"
* Fixed subagents not getting the new folder's `CLAUDE.md` after a `/cd`, and `InstructionsLoaded` hooks not firing for that folder's `CLAUDE.md`, `AGENTS.md` and rules
* Fixed Bash commands sometimes running in the wrong folder when a shell startup file, such as `.bash_profile`, changes directory
* Fixed a symlinked `.git/hooks` or settings file sometimes being deleted after a sandboxed command on macOS and Linux; it is now renamed, and Claude tells you
* Fixed stopping a status line, hook, or shell command on macOS and Linux sometimes terminating an unrelated process that had been given the same process ID
* Fixed connectors sometimes having no tools when their server refused a setup message
* Fixed a claude.ai connector being hidden in interactive sessions by a plugin's MCP server at the same address that you hadn't signed in to
* Fixed forms from MCP servers: some were cancelled after a sign-in or reconnect, the first stayed open after the server cancelled it, and HTTP tool calls timed out after 60 seconds while one was open
* Fixed dated model IDs such as `claude-haiku-4-5-20251001` failing on Microsoft Foundry when the deployment has its default name
* Fixed the `anthropic-user-profile-id` custom header having no effect on Amazon Bedrock, also through `claude gateway`: the ID now goes in the request body, for models that accept it
* Fixed OpenTelemetry export over gRPC with TLS to a collector set by IP address
* Fixed `CLAUDE_CODE_MAX_TOOL_USE_CONCURRENCY` not limiting how many of a reply's tool calls run at once
* Fixed the Read tool showing garbled text for many UTF-16 files that have no byte-order mark
* Fixed `/code-review <number>` reviewing the checked-out branch instead of that pull request in cloud sessions with a newer GitHub CLI
* Fixed `/permissions` and `/config` saying that a change was made when the settings file couldn't be written
* Fixed `claude purge` silently leaving the transcripts of git worktrees outside the project folder; it now warns about them
* Fixed Claude in Chrome setup waiting forever, and `/chrome` showing the installed extension as not detected, on macOS 27
* Fixed an unknown command starting shells until memory ran out on Fedora without `gettext` installed (anthropics/claude-code#115140)
* Fixed links in Claude's replies not showing their address in screen reader mode
* Fixed the folder trust prompt not showing the security guide's address in screen reader mode and in Terminal.app
* Fixed the timers on shell and agent pages in `/tasks` redrawing every second in screen reader mode
* Fixed Ctrl+Backspace, Option+Delete and Ctrl+W not deleting a word in menu text fields in screen reader mode
* Fixed screen magnifiers not following the selected row in `/diff` and other plugin panes. The cursor now moves to that row when `CLAUDE_CODE_ACCESSIBILITY=1` is set
* Linux: Fixed `pkill -f` ending the Bash command that ran it, and `pgrep -f` finding that command's own shell
* Linux: Fixed `~/.claude.json` not being saved, and first-run setup repeating, when the file is writable but its folder is read-only, as in a sandbox
* Remote Control: Fixed `claude remote-control` reopening an archived session at each start, and still refusing to run after an administrator had allowed it
* Remote Control: Fixed deleting a background session sometimes signing you out when your login had expired (regression in 2.1.347)
* Windows: Fixed most cases of editors and scripts failing to save large files, or to move or rewrite files in a slow Git repository, while Claude runs shell commands
* Self-hosted runner: Fixed failed repository downloads staying on the disk and filling it
* Self-hosted runner: Fixed `git fetch` being cut off after two minutes while Gerrit or an older git server prepares a large repository; it now waits up to ten minutes
* Self-hosted runner: Fixed auto mode turns failing with an authentication error behind a gateway that answers its safety check with a 403
* \[VSCode] Fixed permission prompts being answered by accident: by a number typed in the message box, by Enter after you click in the chat and type, or by Enter in Find (anthropics/claude-code#116867)
* \[VSCode] Fixed sessions ignoring the Python environment selected from the status bar
* \[VSCode] Fixed Claude's edit being lost when you typed in the same file on a mapped or `subst` drive on Windows, and rewinding a later message deleting unsaved text that you typed while Claude edited
* \[VSCode] Fixed proposed edits: closing the diff with Save after clicking the chat lost your changes, and your keys went to a chat that the diff covered; the diff now opens behind that chat
* \[VSCode] Fixed an unsent prompt in a Claude tab sometimes being lost when VS Code is closed and reopened
* \[VSCode] Fixed file links in replies opening a same-named file of another folder after Claude moved into a subfolder, and links into that subfolder not opening over Remote Control
* \[VSCode] Fixed Claude treating selected code as current after it had edited part of it, and a selection that you had removed from the message box coming back after you accept or reject an edit
* \[VSCode] Fixed sessions being titled after browser automation when Claude in Chrome is connected
* \[Claude Code on the web] Fixed sessions still showing as Active in a self-hosted environment's admin details after their runner stopped responding; they now read "Runner not responding"
* \[Remote Control] Fixed a session often staying marked unread on your phone after you read Claude's reply in the desktop app
* \[Claude Tag] Fixed people being notified when Claude posted in another Slack thread or channel on their behalf; the post now links to their profile instead of mentioning them
* \[Claude Tag] Fixed pull request descriptions often not naming the person who tagged Claude in a Slack thread started by a bot

**2.1.347**

December 14, 2026

**Added**

* Added `/eval-builder` (beta on paid Claude plans) to test `/code-review` on your past pull requests and see if a `REVIEW.md` change helps
* Added a prompt to allow an action that auto mode blocked, shown when Claude stops without it. For a command in the terminal, press `ctrl+x y` to always allow it or `ctrl+x o` to allow it once
* Added a prompt in VS Code and background sessions before a conversation continues on a different account or organization than it started on (rolling out)
* Added a check on macOS, Linux and WSL that refuses to `rm` your home folder, the whole disk or a top-level system folder, even in a script; not on self-hosted runners or with a temporary config folder
* Added `/desktop` and `claude --desktop` for people signed in with an API key or a Console account; `/desktop` asks before it copies your session to Claude Desktop
* Added company sign-in through device management: set `inferenceIdpOidc` and `ANTHROPIC_BASE_URL` in managed settings, and people sign in through your identity provider with no `apiKeyHelper` script
* Added skills from MCP servers (beta) on Bedrock, Vertex, Foundry and other clouds, though not in `claude -p`, if an admin sets `disableDirectMcpSkills` to `false` in managed settings
* Added MCP tasks (long-running tool calls) in forks, in subagents in VS Code and Claude Desktop, and in both apps on Bedrock, Vertex and Foundry; `CLAUDE_CODE_DISABLE_MCP_TASKS=1` turns them off
* Added a warning in the last 7 days before an Enterprise Admin Console sign-in expires: at startup, on stderr in `claude -p`, and as a date in `claude auth status`
* Added retries to OpenTelemetry exports over HTTP when the collector can't be reached, and support for IPv6 addresses and `user:password@` in endpoints
* Added search to Claude's Artifact tool, so that it can find your artifacts by title
* Added a warning when removing a plugin marketplace or running `claude plugin prune` can't delete a plugin's saved options or secrets
* Added a warning to `/logout` and `claude auth logout` that names the MCP server logins that could not be revoked
* Self-hosted runner: Added secret rotation without a restart: the orchestrator picks up a new secret from `--environment-secret-file`
* Self-hosted runner: Added a log warning and two `/metrics` gauges for low memory on Linux, and `connected` and `last_error` in `GET /healthz`, which show why a runner isn't polling
* \[VSCode] Added a "Show older messages" button that brings back earlier messages in reopened compacted sessions and in very long ones
* \[VSCode] Added the `claudeCode.transcriptWidth` setting (narrow, medium or wide) for the new look, which now uses more of a wide tab by default
* \[VSCode] Added to the new look: a Delete button in a chat's session history (anthropics/claude-code#91945), and the minutes left on the prompt cache (anthropics/claude-code#115157)
* \[Claude Code on the web] Added an Owner setting on Team and Enterprise plans that turns off personal cloud environments, so members can start new sessions only in ones shared with the organization
* \[Claude Code on the web] Added a "Download all" button for when Claude sends you several files at once in a cloud session

**Changed**

* Changed (breaking) `CLAUDE_CONFIG_DIR`: when it's set, `~/.claude` instructions stop loading. To keep them, add `@~/.claude/CLAUDE.md` to its `CLAUDE.md` and link its `rules` to `~/.claude/rules`
* Changed (breaking) TLS to refuse trusted root and intermediate certificates that aren't marked as a certificate authority, or that are limited to another use. Reissue them and remove old copies
* Changed (breaking) Bash allow rules such as `Bash(rm *)` and `Bash(sed *)` to no longer cover those commands when `xargs` runs them: they now ask, or are refused in `claude -p`
* Changed (breaking) Agent SDK apps and Claude Code GitHub Actions: read-only Bash commands with shell syntax, such as `$` or brackets, now need the app's permission or a `Bash` allow rule
* Changed plan mode to ask you more often before it plans, where what you want is unclear
* Changed `/remote-control <message>` to turn Remote Control on and send the message to Claude; to name the session, use `/rename`. `/remote-control off` now turns it off
* Changed `claude remote-control --only-plugins claude-science`: root can use it with `--dangerously-skip-sandbox`, it asks about GPUs where there's a job scheduler, and most updates don't make it ask
* Changed a `$N` written after one or two capitals, such as `ID$1`, to stay as written in skills and commands; use `$ARGUMENTS[1]` instead
* Changed `/logout` and `claude auth logout` to ask MCP servers to revoke recently used logins where possible; some servers also sign you out on your other computers
* Changed `/code-review` with no target to review only the current branch of a Graphite or git-town stack. For all of it: `/code-review origin/main...HEAD plus uncommitted changes`
* Changed `/code-review`'s findings: ones about security or your `REVIEW.md` are labeled, and "Important" is gone, because any finding with no label is important
* Changed recovery from unexplained 400 errors behind gateways and on Bedrock, Vertex and Foundry: Claude Code retries once, then turns off optional API features until `/clear`
* Changed Bedrock, Google Cloud and Claude apps gateway requests to carry one more beta header. If a proxy refuses it, let it through, or drop them all with `CLAUDE_CODE_DISABLE_EXPERIMENTAL_BETAS=1`
* Changed the wait for a first response on custom base URLs, gateways, Bedrock, Vertex and Foundry to end at 5 minutes instead of 5 to 6. To wait longer, raise `CLAUDE_STREAM_IDLE_TIMEOUT_MS`
* Changed files that Claude saves from connectors and the web, when you're signed in to Claude: only you can read them on macOS and Linux, and macOS and Windows mark them as downloaded
* Changed Claude's `PATH` for the new `rm` check: if Bazel 8 or earlier rebuilds as you and Claude take turns, set `--action_env=PATH=<your PATH>` and `--host_action_env=PATH=<your PATH>` in its config
* Changed OpenTelemetry `claude_code.llm_request` spans: `gen_ai.request.model` drops the `[1m]` tag, and `gen_ai.response.id` is now the message ID, absent on failed requests
* Changed gateway hint headers: teammates in tmux or iTerm2 panes now send `x-claude-code-request-class: subagent` instead of `main`
* Changed mods to keep routine lines, such as loads and reloads, out of the transcript; failures still show
* Self-hosted runner: Changed (breaking) sessions with `--nested-model-access` and server-managed settings: an older Claude Code started inside one is refused. Update it, or turn the option off

**7 improvements**

* Improved `/effort` and `ultrathink` on Bedrock, Google Cloud and the Claude apps gateway: with newer models, changing effort keeps the prompt cache, and `ultrathink` runs its turn at xhigh
* Improved reading on Bedrock, Vertex and Foundry, and with telemetry off: Claude opens short PDFs that you @-mention, reads the first 10 pages of long ones, and finds up to 500 files at once
* Improved compaction on Bedrock, Vertex and Foundry, and with telemetry off: Claude is told which skills were cut short, so that it can load them again
* Improved mouse use in fullscreen mode: scrollbars, panel close buttons and slider arrows are easier to click
* Improved screen reader mode: headings and quotes say what they are, `/` and `@` say how many suggestions there are, and VoiceOver in macOS Terminal reads each reply once it's finished
* Windows: Improved startup time for projects on mapped network drives
* \[VSCode] Improved the new look's speed: opening and switching between long sessions, Find, and the file list after `@`, which now updates as you type

**62 bug fixes**

* Fixed Claude being told to carry on with its last task and ask you nothing after `/compact`, or when a compaction runs just before your new prompt
* Fixed auto mode ignoring what you say when it decides what to allow: to a running subagent, in the terminal when you decline a prompt or plan, and, behind gateways, in answer to Claude's questions
* Fixed `WebFetch` allow rules not covering pages that Claude reads through a subagent: auto mode reviewed each one, and an `ask` rule for `Agent` made them ask, or fail in `claude -p`
* Fixed Claude Code telling you to run `/login` or sign in when a firewall, proxy or organization policy refuses a request (403)
* Fixed Re-authenticate in `/mcp` signing you out of some servers; to revoke the old token, choose Clear authentication first (anthropics/claude-code#113862)
* Fixed MCP tools missing or out of date for a whole session when an HTTP server's first list of them is cut off, or they change while Claude Code loads them
* Fixed messages from a channel (`--channels`) being lost in the terminal when it sent them before Claude Code had listed its tools
* Fixed `claude --continue` in a worktree opening an old copy of a Claude Desktop conversation, and `/resume` listing a stopped background conversation twice or giving Claude an old `CLAUDE.md`
* Fixed `/rewind` leaving agents running that the removed messages had started, and not saying when a file has no usable backup; `--rewind-files` now exits with status 1 if that left nothing restored
* Fixed Claude overwriting saved memories that it hadn't read, or lines that another session had added to `MEMORY.md`
* Fixed Claude deleting or overwriting the wrong cells in Jupyter notebooks whose cells have no IDs
* Fixed subagents restarting after you stop them if a late message arrives from the Claude app, and "Send now" sometimes stopping a subagent instead of moving it to the background
* Fixed subagents being unable to write `.md` files whose names start with report, summary, findings or analysis (anthropics/claude-code#44657, anthropics/claude-code#81475)
* Fixed subagents and tools being unable to open images that you send while Claude is working
* Fixed prices such as `$20` in skills and commands being overwritten by arguments; `$N` is now one digit, so use `$ARGUMENTS[10]` for later ones (anthropics/claude-code#87109)
* Fixed plugins in your own `enabledPlugins` settings not loading when they weren't on your computer yet (anthropics/claude-code#76759), and claude.ai plugins never loading in short `claude -p` runs
* Fixed sessions with `--plugin-dir`, `--mcp-config` or `--agents` still being refused after an admin removed `disableSideloadFlags` from server-managed settings
* Fixed `SessionStart` hooks that append to `CLAUDE_ENV_FILE` adding the same lines at every resume and compaction, which could make every Bash command fail
* Fixed `SessionStart` hook messages not showing after `/clear`, plain text from `mcp_tool` hooks on a prompt not reaching Claude, and plugin `InstructionsLoaded` hooks not running as `claude -p` starts
* Fixed typing freezing for seconds when a hook's `watchPaths` names a huge folder, or at startup when your keybindings file is very large
* Fixed Enter, pressed to send a message at startup, accepting the offer to try fullscreen instead, which restarted Claude Code and lost the message
* Fixed every turn failing after `/effort` or a compaction behind a gateway that drops or rewrites effort settings, and turns failing behind LiteLLM when it falls back to an older model
* Fixed Esc while `/ultrareview` starts saying "cancelled" when the review still ran and could bill you; it now stops it, or says that it couldn't
* Fixed `/cost` and the status line reporting a prompt cache miss that didn't happen after Claude asked the advisor (anthropics/claude-code#114031)
* Fixed the red "Auto-update failed" line staying until you quit, even after a later update check succeeds
* Fixed plan mode in `claude -p` spending turns looking for a tool that isn't there before it gives the plan
* Fixed `claude purge` saying that it deletes memory that it keeps, such as a worktree's; it now warns about what it leaves
* Fixed a repository's git hooks no longer running after Claude Code makes a worktree, if its `core.hooksPath` starts with `~`
* Fixed teammates in tmux and iTerm2 panes leaving their team when you press `←` there or run `/background`, `/tui`, `/setup-bedrock` or `/setup-vertex`
* Fixed path lists such as `@./`: Tab closed the list on Windows, and Enter or Tab could overwrite another word or pick a file with a similar name
* Fixed copied text in fullscreen mode holding extra lines from behind the `@` and `/` menus, or missing words under the "Jump to bottom" label
* Fixed narrow windows cutting off file names in `/memory` and the default model in `/model`, and hiding "don't ask again" for Web Search
* Fixed screen reader mode: prompts in background sessions took only Esc, and VoiceOver skipped new text in macOS Terminal
* Fixed `/design-sync` leaving out some fonts, components and docs, and cropping some toasts and dialogs
* Fixed failed commands being blamed on low inodes when the disk doesn't report how many are free (anthropics/claude-code#113387)
* Fixed connection failures behind company certificates that limit the IP addresses they cover
* Fixed for mods: messages that a compaction hook removed came back on resume, tool calls from some third-party models were lost, and claude.ai connectors asked for a second sign-in
* macOS: Fixed sandboxed commands taking minutes to start on network and cloud drives when a wildcard `Read` deny rule is set (regression in 2.1.346)
* Linux: Fixed Claude Code crashing at startup where a seccomp profile blocks the `personality` system call
* Remote Control: Fixed a message running though you pressed Stop before Claude started on it, and Claude Desktop and VS Code sessions showing as idle while an auto mode prompt waits
* Windows: Fixed a crash at startup when Astrill VPN is installed
* Windows: Fixed folders and file links opening in an Explorer window that you can't see
* Self-hosted runner: Fixed the runner exiting, and stopping all its sessions, when reading one session's output failed
* \[VSCode] Fixed Claude missing unsaved changes in a file that you @-mention
* \[VSCode] Fixed rewinding code deleting text that you had typed, but not saved, before sending the message
* \[VSCode] Fixed edits to a proposed diff being lost when you save it right away or the file changes before you accept it, and a slow format on save losing Claude's next edit
* \[VSCode] Fixed reopened conversations missing their later turns after a question or permission prompt that you left unanswered
* \[VSCode] Fixed turns made in a terminal going missing when you return to the session in the panel, or after Kill Terminal
* \[VSCode] Fixed `/model` saying that it switched back to the session's first model while prompts kept going to another
* \[VSCode] Fixed subagents losing their earlier work ("No transcript found") after you fork or rewind a session
* \[VSCode] Fixed Claude being unable to use the Chrome tab that `@browser` opens or that you pick from its list; `/clear` closes that tab unless you picked a page
* \[VSCode] Fixed @-mention suggestions following links with `search.followSymlinks` off and, in very large folders, missing files or ranking an exact name low
* \[VSCode] Fixed code pasted at the start of a line losing its first line's indentation when you send it
* \[VSCode] Fixed renamed sessions getting their old name back after a large message
* \[VSCode] Fixed the microphone button looking ready before it was recording, so that your first words were lost
* \[VSCode] Fixed sessions that are working, run a background task or use Remote Control still sending usage events after you turn off VS Code's telemetry setting
* \[VSCode] Fixed in the new look: text typed under an open prompt vanished from the fifth line on, and Session history and New session were missing from Cursor's side bar
* \[VSCode] Fixed the plan link doing nothing in the new look while the plan's tab is open (anthropics/claude-code#116606)
* \[Claude Code on the web] Fixed an MCP server's form or link request not appearing in your sessions on self-hosted runners, which could leave Claude waiting until it timed out
* \[Claude Code on the web] Fixed some cloud sessions offering to edit environment settings that couldn't be saved
* \[Claude Code on the web] Fixed scheduled tasks showing a run as completed when it had ended with a question from Claude
* \[Remote Control] Fixed a disconnected terminal session sometimes looking as if Claude was replying after you sent a message; the page now says messages wait until it reconnects

**2.1.346**

December 11, 2026

**Added**

* Added `sandbox.allowNewRepositories` for macOS: with it on, sandboxed commands can clone or create git repositories inside your project
* Added a warning to `claude plugin uninstall` and `/plugin` when a plugin's saved options or secrets may not have been deleted, with what to do next
* Added `OTEL_LOG_SYSTEM_PROMPTS`, which puts custom and appended system prompts on OpenTelemetry trace spans in terminal and SDK sessions; off by default
* Added `error.type`, request settings and tool names to OpenTelemetry spans. Failed turns now have the status error, so check dashboards and alerts that count it
* Added `cc_entrypoint`, the name of the Claude Code app in use, to `metadata.user_id` in requests through an LLM gateway; `CLAUDE_CODE_ATTRIBUTION_HEADER=0` leaves it out
* Self-hosted runner: Added a daily log warning, from 30 days before the environment secret expires, and a metric with its expiry time
* Self-hosted runner: Added `claude_code_self_hosted_runner_session_queue_wait_seconds`, how long sessions waited for a runner, to each runner's `/metrics`
* Self-hosted runner: Added a log line that says what to do when a session can't start because git has no credentials
* \[VSCode] Added support for MCP servers that ask you to open a link, such as a sign-in page, and for their forms in the panel's old look

**Changed**

* Changed auto mode to check Claude's edits to scripts that your `PreToolUse` and `PermissionRequest` hooks run
* Changed `claude -p` with text or JSON output to exit with status 1, not 0, when a skill or custom command can't build its prompt, such as when its shell command fails
* Changed `claude mcp get` to hide secret header and environment values, such as `Authorization` tokens; scripts that read them now get `[REDACTED]`
* Changed results of background MCP tools over 50,000 characters to be saved to a file, to use less context; a tool can raise this with `anthropic/maxResultSizeChars`
* Changed the sandbox on macOS and Linux to keep Claude Code's own program read-only; if your project installs Claude Code or the Agent SDK, run `npm ci` or update that package outside the sandbox
* Changed `OTEL_LOG_TOOL_DETAILS` to also put the names of the tools offered to the model on OpenTelemetry trace spans
* Changed `claude plugin validate` to report files in a plugin's `bin/` folder as a note, not a warning, so `--strict` no longer fails on them
* Changed Bedrock on AWS GovCloud, where `ANTHROPIC_BEDROCK_BASE_URL` names its host, to show long file writes as they're made; `CLAUDE_CODE_ENABLE_FINE_GRAINED_TOOL_STREAMING=0` turns it off
* Linux: Changed (breaking) the sandbox to start your system's `bwrap` and `socat` even if others come first on `PATH`; managed `sandbox.bwrapPath` and `sandbox.socatPath` pick others
* \[VSCode] Changed a turn that a window reload interrupts to go on in the mode you sent it in, instead of in Manual
* \[VSCode] Changed the usage bars to warn at the same percentages as claude.ai

**5 improvements**

* Improved npm 12 installs: when npm skips Claude Code's install script, the error now gives the command that fixes it, and `claude` exits with status 126
* Improved cloud sessions: when your network settings block a site, Claude can now use an allowed official source for the same thing, or ask you to allow the site
* macOS: Improved home-folder searches to cause fewer "access data from other apps" prompts: Claude's built-in `rg` now skips `~/Library/Containers` and `~/Library/Group Containers`
* Windows: Improved how soon PowerShell commands start on Bedrock, Vertex and Foundry, and with telemetry off; `CLAUDE_CODE_DISABLE_SHELL_HEAD_START=1` turns this off
* \[VSCode] Improved how quickly chats open when git is slow to start

**58 bug fixes**

* Fixed Claude often ignoring your next message after you press Esc on `/compact` or a `!` command, or `/rewind` to a command
* Fixed "Summarize from here" in `/rewind` losing part of the conversation when you pick a message that comes before an earlier summary
* Fixed long conversations failing with "Prompt is too long" after a large `CLAUDE.md` changes, and summaries being cut off at the end when the model reaches its output limit
* Fixed deleting a background session in `claude agents` also deleting a worktree that another session uses, with its uncommitted changes
* Fixed cloud and self-hosted sessions sometimes running an old message again after you press Stop, and Stop not ending a `/loop` that sets its own pace
* Fixed subagents ending early, without a result, after they start a Monitor, and sometimes losing their task when they're resumed
* Fixed commands with a `timeout` over 10 minutes being stopped early in `claude -p`, the Agent SDK and cloud sessions
* Fixed Claude sometimes undoing your edits to a file it wrote, after you mention only some lines of that file
* Fixed changes you make in VS Code's diff being dropped when you answer Yes in the terminal, and an edit that waits for your approval being rejected when another agent finishes
* Fixed the `@` list attaching the wrong file, or none, for some names with non-English letters, symbols or spaces
* Fixed Grep missing matches at the end of a line in files with Windows (CRLF) line endings
* Fixed Claude not being able to read part of a Jupyter notebook that's too large to read whole
* Fixed picking a built-in command such as `/login` in the `/` menu running a skill of the same name
* Fixed built-in commands such as `/plan` and `/goal` running twice when a new message interrupts a `UserPromptSubmit` hook
* Fixed Claude not getting a folder's `AGENTS.md` after you `/cd` into it, and `InstructionsLoaded` hooks not firing for a subfolder's `AGENTS.md` when Claude reads a file there
* Fixed skills with `context: fork` reporting only success when their agent hit `maxTurns`, or when `general-purpose` ran because their agent wasn't loaded
* Fixed Claude Code telling you to run `/login` when the API refuses a request for another reason, such as a blocked IP address
* Fixed earlier thinking and the prompt cache being lost when you resume a conversation behind a gateway that has its own names for models
* Fixed Claude not seeing changes to an MCP server's tools until it reconnects, when the server doesn't declare `tools.listChanged`
* Fixed an organization's effort cap of `low` or `medium` not applying when `CLAUDE_CODE_EFFORT_LEVEL` is `auto` or `unset`, or effort is a number
* Fixed Claude still starting workflows after you turn Ultracode off in a conversation that was compacted
* Fixed `/code-review` of a branch in a shallow clone reporting changes that the branch never made
* Fixed `claude plugin eval` in a terminal using an `ANTHROPIC_API_KEY` that you declined, instead of your claude.ai login
* Fixed an extra billed request at startup when `ANTHROPIC_AUTH_TOKEN` holds a Claude apps gateway token outside gateway mode; spend warnings in those sessions now wait for the first reply
* Fixed `/desktop` failing when you run it before your first message
* Fixed forking a `/btw` side question with `f` asking the question a second time
* Fixed `cp` and `sed` asking for permission to edit files in skill, agent, command and `--plugin-dir` folders when they only read them
* Fixed `claude agents` showing a resumed background session twice, and the error for an outdated session not giving the `claude respawn` command that restarts it
* Fixed `claude purge` reporting success when it can't read a transcript folder; it now lists the folder and exits with status 1
* Fixed copied text missing or repeating lines in fullscreen mode when you scroll or drag past the edge while selecting, or make the window shorter
* Fixed the cursor jumping out of the prompt while you type when an MCP server's form is waiting
* Fixed mods' floating boxes covering warnings and queued messages, and clicks landing on the wrong row in fullscreen in VS Code's terminal while a mod shows a clickable element
* Fixed web search failing with a 400 error on Vertex AI when Claude Code doesn't recognize the model ID
* Fixed requests with tools failing on Bedrock when the endpoint refuses the `eager_input_streaming` field
* Fixed plugin marketplaces on Bitbucket failing over SSH on a computer that trusts only one of `bitbucket.org` and `ssh.bitbucket.org`
* Fixed the error for adding an Anthropic web address as a plugin marketplace, which now names the official marketplace to add instead (anthropics/claude-code#64795)
* Fixed Git over SSH failing in the sandbox despite `allowRead` on your key, when `~/.ssh` or its files are symlinks or `allowRead` also lists `~`
* macOS: Fixed "Not logged in" at startup and remote MCP servers asking you to sign in again when the keychain is slow, and the keychain locking again after you enter its password
* macOS: Fixed `sysctl` failing in the sandbox for values that the sandbox allows, such as `hw.ncpu`; ones that it refuses are now left out of the output with no error
* Linux: Fixed sandboxed commands silently losing what they write to a hidden `~/.ssh`, `~/.aws` or `~/.okta`; most such writes now fail with an error
* Remote Control: Fixed messages that you type in a terminal being lost when the Claude app opens the same conversation again
* Remote Control: Fixed each notification starting a turn that fails after your stored sign-in expires, in terminal and `claude -p` sessions
* Windows: Fixed scripts that Claude pipes to another program in Windows PowerShell 5.1 losing their first command, and mouse hover in fullscreen in older versions of Windows Terminal
* Windows: Fixed MCP servers added in a terminal missing in VS Code for the same folder, and the other way round
* Self-hosted runner: Fixed most cases of a session resumed on a kept disk undoing a teammate's work: if a file its branch added differs or uses a git filter, it starts from its original branch again
* Self-hosted runner: Fixed a setup or Stop hook running twice at once when user settings list it in the background and project settings in the foreground
* \[VSCode] Fixed Claude's edit missing from an open file, or lost at your next save, when you type in the file at the same time
* \[VSCode] Fixed unsent text in a Claude tab being lost when VS Code restarts its extensions
* \[VSCode] Fixed chats missing from the session list, and blank after a reload, when their prompts begin with a tag such as `<task>` and no title was made
* \[VSCode] Fixed a double-click on a collapsed permission prompt's arrow pressing one of its answers
* \[VSCode] Fixed typing `/review` or `/new` running a built-in command instead of your own command of that name
* \[VSCode] Fixed Rewind code deleting or reverting files that only the original session edited, in a session forked at a message sent while Claude was working
* \[VSCode] Fixed session groups disappearing when you change groups in two windows of the same repository
* \[VSCode] Fixed the extension being blocked as modified in Cursor when signature verification is on
* \[VSCode] Fixed selected lines staying attached to your next message in Claude Code's terminal after you close their file (anthropics/claude-code#58886)
* \[VSCode] Fixed voice dictation being off while `CLAUDE_CODE_DISABLE_NONESSENTIAL_TRAFFIC` is set, and its shortcut not working on Hindi, Bengali, Tamil and similar keyboards
* \[VSCode] Fixed session search not finding two-character Chinese, Japanese and Korean words in messages
* \[VSCode] Fixed file links such as `__init__.py` in Claude's replies losing their underscores

**2.1.345**

December 10, 2026

**Added**

* Added a way to resume workflows that failed or that you stopped: press `p` in `/workflows`. Agents that had finished don't run again
* Added Shift-click to select text in fullscreen mode without dragging. Click the start, then Shift-click the end. Works in terminals that pass Shift-clicks to Claude Code
* Added a notice for subscribers that fast mode draws from usage credits: at startup when it's on, and in `/fast`
* Added automatic model switching for messages that safeguards flag as cryptanalysis: Fable 5.2 switches to Fable 5.1, and Opus 5.5 to Opus 5
* Added Workforce Identity (Vertex AI) and Microsoft Entra ID (Foundry) sign-in to `/login`, for organizations managed in Anthropic's Enterprise Admin Console; it replaces gcloud or az
* Added `permissions.webFetchAllowRulesSkipAsk` to managed settings: Claude then fetches the sites that you allow without asking, even if a rule makes it ask about all others
* Added the managed setting `sandbox.allowManagedExcludedCommandsOnly`: with it, only admins can exclude commands from the sandbox
* Added `model` and `context_window.context_window_size` to what tool, permission and Stop hooks receive
* Added to OpenTelemetry: `canonical_model`, which names a model the same way on every provider, each request's cost and context window size, and an event for plugins that don't load
* Added warnings on Bedrock and Vertex when your region settings don't fit your model, or when only some of your model settings have `[1m]`
* Self-hosted runner: Added log lines and metrics on how long each step of a session's start takes, and on tool calls that a failing `PreToolUse` hook didn't check
* Self-hosted runner: Added warnings when Anthropic stops trying to start a runner for a session, and when `--exec-path` names a file that can't be run
* \[VSCode] Added tools that let Claude see your recent terminal commands with their output, and list your open tabs; permission rules can make each ask, or turn it off
* \[Claude Code on the web] Added a message box to a running subagent's panel in most new cloud and Remote Control sessions (Remote Control needs Claude Code v2.1.339 or later)
* \[Claude Code on the web] Added a "Retry on any runner" option for admins when a queued session in a self-hosted environment is being kept off runners that already failed it
* \[Remote Control] Added the Fast mode switch to the model menu at claude.ai/code, shown in sessions where fast mode is available (requires Claude Code v2.1.340 or later)

**Changed**

* Changed plan mode: Claude now decides whether to use Explore and Plan agents, and suggests plan mode only when the right approach is unclear
* Changed what happens after Claude asks you a question: other actions that it had planned in the same reply no longer run, and Claude decides again with your answer
* Changed auto memory: Claude can again act on a go-ahead that you asked it to remember, such as "always push after you commit", without asking each time
* Changed `/release-notes` to `/changelog`, which shows what's new since your last update and can be searched; the old name still works
* Changed `claude login` and `claude logout` to point you to `claude auth login` and `claude auth logout`, instead of starting a session
* Changed auto mode to ignore approvals from hooks of skills, commands and agents; hooks in your settings and plugins can still approve
* Changed auto mode to check sandboxed Bash commands like any other: `sandbox.autoAllowBashIfSandboxed` no longer approves them, and an ask rule on all of `Bash` asks for them too
* Changed `/model` on Bedrock and Vertex to also list versions older than one pinned with a setting such as `ANTHROPIC_DEFAULT_OPUS_MODEL`; use `modelPicker` to set your own list
* Changed macOS managed preferences profiles: `cleanupPeriodDays` and `desktopSessionCleanupPeriodDays` under `Settings` are ignored again, as before 2.1.341. Set them outside `Settings`
* Changed computer use on macOS: when you type a new prompt, Claude can again use the apps that you allowed in the last 24 hours
* Changed the sandbox to look for `@anthropic-ai/sandbox-runtime` on your PATH; if Java tools lose the network, reinstall it with `--prefix ~/.npm-global`
* Changed (breaking, since 2.1.283) managed `sandbox` settings that hold an invalid value: they're no longer ignored, and can restrict commands or stop startup. `claude doctor` lists most such values
* Changed for Workforce Identity admins: before people update, register the redirect address that ends in `/gateway-sign-in/callback` with your identity provider, or they can't sign in
* Changed for Claude Desktop admins: when only `allowedWorkspaceFolders` turns the sandbox on, sandboxed commands in the Code tab can again read saved SSH and cloud logins
* Windows: Changed `claude purge` to leave data in place and exit with status 1 in a few setups, such as `~/.claude` linked to a network share; its output lists what to delete by hand
* Self-hosted runner: Changed resumed sessions on a kept disk with `--push-outcome-on-release`: old copies of files can undo a teammate's work when you commit. Use a new disk for each session
* Self-hosted runner: Changed (breaking) what Claude Code passes to git. If you put your own `git` script in git's place and it blocks what it doesn't know, sessions and plugin installs can fail
* Self-hosted runner: Changed (breaking) who can edit a runner's `--base-dir` on macOS and Linux: other sandboxed sessions must start in it, or allow it in user or managed settings
* Self-hosted runner: Changed (breaking) runners with `--hooks-dir`: the runner or a session can now fail to start if that folder hangs or errors for 60 seconds
* Self-hosted runner: Changed (breaking, in 2.1.283) a wrapper's `--system-prompt` or `--append-system-prompt` text to add to the server's prompt. To replace it, use the flag's `-file` form
* Self-hosted runner: Changed (breaking, since 2.1.283) Anthropic-managed git behind a proxy that inspects TLS: set `GIT_SSL_CAINFO` to its CA file, since `GIT_SSL_NO_VERIFY` may no longer be enough
* Self-hosted runner: Changed `--push-outcome-on-release`: a slow push can hold its session for up to 15 minutes. Give a runner at least 110 seconds to stop
* Self-hosted runner: Changed on-demand runners: they keep trying to register, and `/healthz` doesn't answer meanwhile. Give a liveness probe two minutes or more
* Self-hosted runner: Changed background hooks in the host's `settings.json` to run even if a project lists the same hook; list it in one place, or it can run twice
* Self-hosted runner: Changed log lines that your alerts may match: look for `account workload drained` when a runner exits, and for `RefreshToken call:` and `IssueSessionToken call:`
* \[Claude Tag] Changed Claude Tag in Slack from beta to generally available on Team and Enterprise plans

**11 improvements**

* Improved startup: the prompt can now appear up to 2 seconds sooner
* Improved screen reader mode: MCP questions and forms, tabs and `/diff` now say what's selected, and Ctrl+C clears the text field in prompts
* Improved screen reader mode: Up and Down move through the `/` and `@` suggestions, and Enter runs a command only if you arrow to it or type its full name
* Improved automatic session titles: they now name the goal of the work
* Improved costs behind an `ANTHROPIC_BASE_URL` proxy: status lines of subagents now use far fewer tokens
* \[VSCode] Improved CPU use while Claude replies, and how fast long, compacted sessions open
* \[VSCode] Improved permission prompts and questions in a short chat panel: No and Submit are less often out of view
* \[Claude Code on the web] Improved /autocompact: the size you set is now saved for most of your later cloud sessions on the same model (in a terminal or VS Code, this needs v2.1.340 or later)
* \[Claude Code on the web] Improved one-time, Run now and API-triggered scheduled task runs: most that hit a temporary problem while starting are now retried instead of failing
* \[Claude Code on the web] Improved the card shown when Claude can't access a repository you want in a cloud session: it can now name it, and "See how to fix" opens a check of your GitHub access
* \[Claude Code on the web] Improved the message when repositories or branches can't load because your GitHub email is unverified: it now links to GitHub's email settings

**52 bug fixes**

* Fixed `npm install` on Node.js 18 and 20 installing 2.1.197, a version from June: unless you pin a version, you now get the current one
* Fixed conversations staying stuck on "Prompt is too long" when your MCP tools are too large for one request (anthropics/claude-code#102389)
* Fixed MCP servers being skipped for up to 15 minutes after you correct their settings, and long calls to local MCP servers timing out when your computer wakes from sleep
* Fixed an unrelated program sometimes being ended when Claude Code stops a local MCP server, on macOS and Linux
* Fixed plugins being uninstalled after a rename when their marketplace can't be read, and no longer loading after a marketplace's update brought a bad `marketplace.json`
* Fixed `claude plugin install` failing for official plugins on a computer where you had never opened Claude Code
* Fixed plugin marketplaces on Bitbucket failing over SSH after Bitbucket's move from bitbucket.org to ssh.bitbucket.org
* Fixed `/model` on Bedrock, Vertex and Foundry leaving you on a model that your account can't use, and hiding other versions of the model you're on
* Fixed `/model` showing and running the wrong default model for Enterprise members who had saved a model, when their admin had set a default
* Fixed resumed conversations behind an `ANTHROPIC_BASE_URL` gateway switching to another model ID, which could make your next message fail
* Fixed rewind overwriting your own changes to a file after Claude's edit to it was refused
* Fixed pictures and documents being removed from the conversation without notice when the API refuses one
* Fixed background hooks failing silently: you now see when one fails, and Claude gets the message of an `async` hook that exits with code 2
* Fixed hooks in a project's settings getting the wrong `$CLAUDE_PROJECT_DIR` after `/cd`, and a CLAUDE.md that a `SessionStart` hook creates not being read
* Fixed rules in `~/.claude/rules` being ignored when that folder has a link that Claude Code can't read
* Fixed worktree sessions and subagents refusing ordinary Bash commands, such as loops and `source`
* Fixed Bash commands of parallel subagents waiting, sometimes for minutes, in repositories where `git status` is slow
* Fixed subagents in a scheduled task getting the whole task and sometimes doing all of it (anthropics/claude-code#115578)
* Fixed subagents' worktrees staying locked after their background work ended, or being deleted when a message arrived as the subagent finished
* Fixed Claude waiting for background agents that had already finished, after you rewind, retry or edit a message
* Fixed Stop and Esc not ending a command that the "Send now" button had moved to the background
* Fixed `/stop` typed in `claude agents` starting a new session; it now tells you to open the session you mean and run `/stop` there
* Fixed long background sessions stalling on the first turn after a restart
* Fixed `/code-review` asking for permission at every read when the branch or commit isn't checked out
* Fixed "Unknown skill" errors when Claude calls a skill it just saved with Write or Edit in an existing skills folder
* Fixed auto mode blocking ordinary work as if it were a way around tools that Claude Code itself had turned off, such as PowerShell on Windows
* Fixed Claude still saving memories in an open conversation after you turn auto-memory off
* Fixed `claude purge` reporting success while leaving data behind when `~/.claude/projects`, or a project's folder in it, is a symlink; it now exits with status 1 and lists what to delete by hand
* Fixed high memory use at each prompt in sessions where Claude edits very large files
* Fixed small or narrow windows hiding the selected option in questions and `/model`, "don't ask again" in prompts for MCP tools, and long setting names in `/config`
* Fixed copied text being repeated or out of order when you scroll while selecting in fullscreen mode
* Fixed macOS asking for access to your folders for no clear reason when you start Claude Code in your home folder
* Fixed sandboxed commands sometimes not starting on Linux when a folder they can't write to is inside one they can't read (anthropics/claude-code#111621)
* Fixed `CLAUDE_CODE_SUBPROCESS_ENV_SCRUB` on Linux stopping Bash from loading `~/.profile`
* Fixed `/voice on` being refused as an unknown mode (anthropics/claude-code#113361)
* Fixed an `opusplan` row from the `modelPicker` setting not showing in `/model` (anthropics/claude-code#89690)
* Fixed OpenTelemetry's active time counting the time that a computer slept during a reply (anthropics/claude-code#109242)
* Fixed cloud and Remote Control sessions sometimes waiting forever on a permission prompt, ignoring a model switch, or replacing the permission mode you picked
* Remote Control: Fixed sessions ending after one refused request on a computer whose clock is ahead, and `claude remote-control` writing screen codes into log files
* Remote Control: Fixed a session keeping its old name when you rename it while the terminal or VS Code is closed
* Windows: Fixed garbled command output in Japanese, Chinese and Korean, and slow downloads and zip commands in PowerShell
* Windows: Fixed subagents and workflows failing when your computer wakes from sleep
* Self-hosted runner: Fixed sessions with `--push-outcome-on-release` losing their commits after a slow push
* Self-hosted runner: Fixed runners exiting on output that they can't handle, and taking sessions with no usable temporary folder; those with a work order now keep trying to register
* \[VSCode] Fixed pressing Enter twice, after typing a message under a permission prompt, approving the request
* \[VSCode] Fixed the session list starting your MCP servers and running your session hooks each time a window opens
* \[VSCode] Fixed the window freezing when Claude reads part of a very large file
* \[VSCode] Fixed `/model` typed in the Claude panel not saving the model for new chats
* \[VSCode] Fixed the model picker on Bedrock, Vertex and Foundry leaving you on a model that your account can't use
* \[VSCode] Fixed a chat taking the keyboard from the file or chat you type in when its permission prompt closes by itself
* \[VSCode] Fixed sign-in to your company's organization being refused while you're signed in to another one, and an MCP server's "Reopen sign-in page" leading to a dead page
* \[Claude Code on the web] Fixed Add repository in a cloud session showing nothing in the side panel while Claude is working; the repository you pick now appears there right away

**2.1.341**

December 9, 2026

**Added**

* Added `customHeadersHelper`, a setting for a command that adds HTTP headers to model requests, for gateways that need a short-lived token
* Self-hosted runner: Added `--health-host 127.0.0.1`, a `/readyz` page on the orchestrator, and metrics for refused model requests and for how sessions are released
* Self-hosted runner: Added startup warnings for hooks that can't run and host config that can't be read
* \[Claude Code on the web] Added automatic resuming of subagents after a cloud session restarts; you can still answer their permission prompts
* \[Remote Control] Added "Compare against" to a session's Changes pane at claude.ai/code, to compare its pushed commits with another GitHub branch
* \[Claude Tag] Added a read-only level for github.com repositories in admin settings, so Claude can read a repository from Slack but can't push or comment

**Changed**

* Changed sandboxed commands to no longer read saved SSH, cloud and similar logins by default; allow one with `sandbox.filesystem.allowRead`, or all with `sandbox.credentials.preset` set to `"none"`
* Changed for Claude Desktop admins: hiding saved logins is paused in Desktop, except with telemetry off, or on third-party providers where Claude Code's own settings turn on the sandbox
* Changed for Claude Desktop admins: to keep access, set `sandbox.credentials.preset` to `"none"` in managed settings; without `parentSettingsBehavior: "merge"`, any setting there turns the sandbox off
* Changed demo mode (`IS_DEMO`) and background sessions to ask for folder trust; to skip it, set `projects["<path>"].hasTrustDialogAccepted` to `true` in `~/.claude.json` (use `/` in Windows paths)
* Changed Claude to ask before it uses a worktree of another repository, such as a submodule, that you haven't trusted
* Changed `claude -p` to stop before continuing another account's or API key's session (rolling out). `--allow-account-switch` or `CLAUDE_CODE_DISABLE_ACCOUNT_DIALOG=1` lets it continue
* Changed auto mode to tell Claude to stop only the programs it started, unless you ask it to stop another
* Changed claude.ai connectors that your organization limits: tools without a setting of their own now ask before every use
* Changed how MCP sign-in picks its local port: if your provider accepts only one port, set it with `--callback-port`
* Changed the "You should know" plugin to show notes less often
* Changed key hints in dialogs to lower case, such as `enter to confirm`; update any scripts that look for the old text
* Gateway: Changed the gateway to start with a warning, instead of not starting, when a `desktop` setting is one that Claude Desktop has removed
* Windows: Changed Bash to refuse most commands whose backslashes a `PreToolUse` hook doubled. Remove such a hook: since 2.1.340 it isn't needed, and it can make `rm` delete the wrong files
* Windows: Changed Bash commands to ask before they write, move or delete shortcuts (`.lnk`) and system files
* Self-hosted runner: Changed the git commands that start a session; a `git` wrapper must allow new ones, such as `symbolic-ref`, `for-each-ref`, `version` and fetches into `refs/worktree/`
* Self-hosted runner: Changed how sessions with very long tool lists start: a wrapper script must pass on `--session-args-file`, `--sdk-url` and `CLAUDE_CONFIG_DIR`, and start this version or newer
* \[VSCode] Changed permission prompts and questions to leave the keyboard in the message box, so you can keep typing when one appears
* \[VSCode] Changed chats to start only in folders that you trust, including your home folder

**10 improvements**

* Improved compaction speed: `/compact`, auto-compact and `/rewind` now write the summary directly, without a draft first
* Improved how quickly plugins load when you have many, especially on Windows
* Improved the agents view: while it's open, agents that have finished usually stay ready for up to 4 hours instead of one
* Improved plan approval: if you start typing while "Yes" is selected, your words now go to Claude as feedback
* Improved Linux and WSL: Claude Code now says why when the sandbox can't start
* Improved cloud sessions: Claude can now tell when your network settings blocked a site, so it's less likely to try other sites
* Improved managed settings: turning auto mode off for your organization now also applies to running sessions, soon after they next enter auto mode
* \[VSCode] Improved the speed of long chats, and of session history with many sessions
* \[Claude Code on the web] Improved the error when a session can't start in a self-hosted environment: it can now say that the repository couldn't be prepared or the branch or tag couldn't be found
* \[Remote Control] Improved choosing where a new session starts at claude.ai/code: you now pick a computer first, then one of its folders

**56 bug fixes**

* Fixed sessions starting in auto mode when `"defaultMode": "default"` is at the top level of your managed or user settings; they now start in manual mode
* Fixed plugins and skills from your claude.ai account not syncing when `DISABLE_TELEMETRY` or `DO_NOT_TRACK` is set, or when your editor's telemetry is off in VS Code
* Fixed remote MCP servers asking you to sign in again after several sessions used them at once, and your answer to a server's question sometimes being lost
* Fixed images sometimes being dropped from the conversation
* Fixed compaction failing in conversations with many large images, and some turns that read many large files ending with "Autocompact is thrashing"
* Fixed scheduled tasks sometimes running in several sessions at once, or not running in a background session that was restarted
* Fixed background sessions sometimes repeating their first prompt or a tool call after a restart
* Fixed background sessions on macOS losing their sign-in and network access after you log out of your Mac; they now restart the next time you open `claude agents`
* Fixed auto mode denying some actions on models such as Sonnet 5.5 and Haiku 5.5; its notice about billed safety checks now waits for your answer
* Fixed "Always allow" rules being asked for again after you accept a plan in the desktop app or an IDE
* Fixed resumed sessions sometimes missing earlier messages in `claude -p`, and refusing edits to files that hadn't changed
* Fixed `claude -p` printing a blank line, instead of the error, when a built-in command such as `/compact` fails
* Fixed `/model` and `/fast` sometimes saying that fast mode is on when it isn't
* Fixed memory growing by a gigabyte or more when Claude edits large files many times in one turn, in the desktop app, VS Code and `claude -p`
* Fixed Claude working outside its worktree after you rewind or edit a message in the desktop app
* Fixed Claude's `pkill` commands on macOS sometimes ending other sessions in the desktop app
* Fixed `claude doctor`, `claude update`, `/status` and plugin installs hanging for up to 10 minutes when npm or git doesn't respond
* Fixed freezes when you expand a very large diff, import another agent's settings with thousands of MCP servers, or change thousands of files that a `FileChanged` hook watches
* Fixed finished subagents not getting your messages after you move a session to the background
* Fixed the agents view forgetting your `/model`, `/effort` and `/fast` choices for new sessions after an update
* Fixed failed Xcode, Swift and Android Gradle test runs not being marked as failed when their output was piped through another command
* Fixed Claude Code sometimes undoing another program's edit to `settings.json`, and deleting mistyped permission rules before it could warn you about them
* Fixed MDM and `managed-settings.json` rules, except `cleanupPeriodDays`, being ignored when server settings hold nothing valid; they can now stop startup (`sandbox.failIfUnavailable`)
* Fixed settings in a macOS managed preferences profile being ignored when they're under a `Settings` key; a `cleanupPeriodDays` there now deletes older conversations
* Fixed Vertex requests being refused since 2.1.340 when your credential file names your own token service; if they still are, set `CLAUDE_CODE_GOOGLE_CREDENTIAL_HOSTS` to its host in the environment
* Fixed Bedrock requests failing in the desktop app on networks that need a proxy, when your AWS profile assumes a role
* Fixed `claude --teleport` not accepting session links, and `/teleport` asking you to sign in again when it didn't need to
* Fixed `/code-review` not following a repository's REVIEW.md in cloud sessions
* Fixed cloud sessions sometimes leaving a message unanswered, ignoring Stop, or bringing back a message that a rewind had removed
* Fixed Claude in Chrome switching to another session's browser, and saying that no browser is connected when the connection had stopped answering
* Fixed the terminal being left unusable when `claude attach` is killed, and the keyboard staying stuck after another program exits; pressing Enter now brings it back
* Fixed words like "down" or "escape" acting as keys in menus and questions when you type quickly or dictate
* Fixed fullscreen mode sometimes not copying the text you selected, and not following new output after you scroll to the bottom
* Fixed missing items in very long lists, tables inside lists showing as plain text, and Hindi, Bengali and similar text being cut at the right edge of the window
* Remote Control: Fixed the connection ending after one refused request, and Claude starting again by itself after you press Stop all tasks
* Remote Control: Fixed session titles changing after a reconnect, and new names not reaching VS Code or the Claude apps
* Remote Control: Fixed phones and the web not telling you when a safeguard switched the conversation to another model
* Windows: Fixed commands that Claude runs continuing after you quit the app, and background commands after you rewind
* Windows: Fixed folders that you trusted in VS Code being asked about again in a terminal, and the other way round
* Self-hosted runner: Fixed sessions failing to start when Anthropic's API asked the runner to wait, when their tool lists were very long, and after some failed or leftover git fetches
* Self-hosted runner: Fixed all sessions ending when the runner ran out of open files, and sessions left running after the runner had an internal error
* Self-hosted runner: Fixed sessions' worktrees being deleted when the server or a proxy refused the session, and sessions picking up another conversation
* Self-hosted runner: Fixed the runner not exiting while a program that a post-session hook started still runs, and ignoring time limits and shutdowns when a hook prints without end
* \[VSCode] Fixed text in the message box being lost when a session reopens after a window reload, or when the Claude tab moves to another window
* \[VSCode] Fixed chats and session history going missing when the open folder is the top of a Windows network share
* \[VSCode] Fixed chats not starting on Amazon Bedrock when the AWS sign-in takes longer than a minute; its link and code now show while you wait
* \[VSCode] Fixed pasted text over 50,000 characters being refused: up to about 150 KB is now attached
* \[VSCode] Fixed "Something went wrong" errors when another extension or a page translator changes the chat's text
* \[VSCode] Fixed new sessions starting at Extra high effort after you moved the effort slider up to Max
* \[VSCode] Fixed `@terminal` mentions sending another terminal's output, or none
* \[VSCode] Fixed links that open Claude Code cutting off or garbling their prompt
* \[VSCode] Fixed Claude in the terminal not knowing which file is open until you click in it
* \[VSCode] Fixed Claude continuing to run after you archive an idle chat from Session history
* \[Claude Code on the web] Fixed recurring scheduled tasks sometimes being skipped when their session couldn't start, and showing as finished while subagents were still working
* \[Claude Code on the web] Fixed the working indicator and Stop button disappearing after you set a goal with `/goal`
* \[Code Review] Fixed placeholder names in angle brackets, such as an ID in a URL path, sometimes missing from review comments on GitHub

**2.1.340**

December 8, 2026

**Added**

* Added `lockedEffortLevel` to managed settings, so admins can lock the effort level for their organization
* Added Google sign-in in `/login` for organizations that use Vertex AI and are managed in Anthropic's Enterprise Admin Console; it's used instead of your own gcloud credentials
* Added warnings when a plugin that your organization set up can't be installed, and when `claude -p` can't save its transcript
* Gateway: Added `managed.require_loaded_settings`, which refuses requests from people whose Claude Code hasn't loaded your organization's settings
* Gateway: Added sign-ins, and each request's IP address and user agent, to the audit events
* Gateway: Added startup warnings for four settings that Claude Desktop stops accepting on December 17, 2026, such as `chatTabEnabled`
* \[Claude Code on the web] Added live output for more commands in some cloud sessions, so you can follow them while they run
* \[Claude Tag] Added a record in the Compliance API, on Enterprise plans and with Slack IDs, when Claude is first added to or used in a Slack channel

**Changed**

* Changed accept edits mode to ask before every `mv`; headless, background and scheduled runs in that mode now need an allow rule such as `Bash(mv *)`
* Changed auto mode to block browser and simulator actions from MCP servers, such as Playwright clicks, when its safety check flags them, even if a rule allows them
* Changed computer use on macOS 15 or later to work in the background, so you can keep using your Mac; to go back, change "How Claude uses the apps you allow" in `/config`
* Changed Claude Code to usually stop when a Team or Enterprise login expires, instead of continuing on a saved Console sign-in
* Changed Remote Control to stop when the computer signs in to a different account, and in the desktop app to start without earlier messages that belong to another account
* Changed plugins from third-party marketplaces: most edits to a plugin's marketplace listing now reach you only with a new version or a reinstall
* Changed plugin downloads to fail when git can't apply an address rewrite (`insteadOf`) from your git template
* Changed skills, commands, and agents from a project or plugin to not load if the frontmatter at the top of their file is over 64 KB; `/status` names the file
* Changed Esc to also cancel a workflow that you asked to resume while Claude was working
* Changed the "You should know" plugin to ask why you dismissed a note only about one time in five
* Windows: Changed how Bash commands treat backslashes, to match Git Bash; check skills and instructions for commands with two backslashes in a row
* Self-hosted runner: Changed (breaking) sessions to use the cloud provider and sign-in command in `managed-settings.json`, on your cloud bill; before you update, delete any there that you don't want
* Self-hosted runner: Changed the orchestrator to delete the files it wrote to `--debug-dir` when it exits
* \[Claude Code on the web] Changed archiving an idle cloud session to usually skip the confirmation when background tasks are running; archiving can stop them

**9 improvements**

* Improved the speed of diffs for small edits in very large files
* Improved cloud scheduled tasks: if nobody answers when Claude asks to open a web page, it now searches for the page instead
* Windows: Improved memory use, by about a quarter for each session, and how quickly hooks start on Bedrock, Vertex and Foundry
* \[VSCode] Improved memory use, mostly in long sessions, and fixed a short freeze when a very long session opens
* \[VSCode] Improved how quickly Claude Code first starts after you install the extension, on macOS 14 or later
* \[VSCode] Improved the start screen in the new look: recent sessions now show which one needs your input
* \[Claude Code on the web] Improved files you have open: they now usually update while Claude edits them, not only when it finishes
* \[Claude Code on the web] Improved cloud sessions to accept more images in one message
* \[Claude Code on the web] Improved scheduled tasks that can't run because GitHub isn't connected: their page now usually says so

**44 bug fixes**

* Fixed Claude Code crashing in Intel (x64) Linux containers on Macs with Apple silicon
* Fixed messages sometimes missing from a resumed conversation after Claude Code was killed in the middle of a response
* Fixed Claude Code hanging when git doesn't respond, such as when you quit, resume a session or use a worktree
* Fixed pasted text being lost when you paste twice in quick succession, and some garbled non-English characters
* Fixed a message you type at startup being taken as your answer to the question about Remote Control
* Fixed computer use not being available after you sign in until you restart Claude Code
* Fixed Code Mode sometimes closing questions and permission prompts before you could answer, and holding back your messages while a background agent was busy
* Fixed Code Mode stopping when it took over 20 seconds to read or edit a file; it now waits up to 5 minutes
* Fixed long waits with nothing on screen after an API error when telemetry is turned off
* Fixed auto mode refusing many actions that one of your hooks had changed
* Fixed MCP tools staying unavailable after a slow reply from a remote server, calls hanging after a bad reply, and results with many images being cut short
* Fixed HTTP hooks at `localhost` being refused on some computers, and SessionStart hooks' output not reaching Claude after you edit an earlier message in the desktop app
* Fixed artifacts that couldn't be published after `/clear`, a rewind or a fork, couldn't be opened after switching accounts, or were wrongly reported as missing
* Fixed `pkill` and `kill` commands that Claude runs sometimes crashing the desktop app or ending their own session
* Fixed Claude being told, in side chats and forks in the desktop app, that running background commands had stopped
* Fixed `/goal clear` doing nothing in the desktop app while Claude is working
* Fixed a `grep` or `diff` that was killed being reported as "No matches found" or "Files differ"
* Fixed pressing Esc in a cloud session sometimes stopping background agents too
* Fixed messages to a running subagent being refused in organizations that turn on the security-guidance plugin
* Fixed some plugins being turned off by an update (regression in 2.1.339)
* Fixed `claude respawn --all` repeating shell commands that had already run, and leaving finished background sessions on the old version after an update
* Fixed Ctrl+C and Ctrl+D doing nothing at some prompts, such as the ones about Chrome and Remote Control
* Fixed a mistyped `maxEffortLevel` or `forceLoginMethod` in managed settings being ignored without a warning
* Fixed `/logout` not being available on Bedrock, Vertex and Foundry in organizations managed in Anthropic's Enterprise Admin Console
* Fixed Claude Code crashing when `~/.claude.json` contains an invalid value
* Fixed Claude Code not starting when `NODE_OPTIONS` has `--inspect` in it
* Fixed workflows sometimes stopping with a "bad file descriptor" error
* Fixed a freeze when a long file or notebook cell is shown in a very narrow window
* Fixed descriptions of running commands not showing in Hindi, Thai and some other languages
* Remote Control: Fixed messages being lost when Claude Code closed or restarted before Claude had read them
* Windows: Fixed tools of local Python MCP servers hanging when they start another program, such as Git
* Windows: Fixed commands that hang or keep running after you stop them, on an unreachable network drive or over SSH
* \[VSCode] Fixed typed text being lost and clicks being ignored in the chat panel, and keyboard shortcuts acting on the open file after you answer a prompt
* \[VSCode] Fixed the session list showing deleted sessions, and sometimes failing to load Web sessions
* \[VSCode] Fixed suggested tasks starting in your default mode instead of the one their session uses
* \[Claude Code on the web] Fixed Claude sometimes starting again just after you press Stop in a cloud session
* \[Claude Code on the web] Fixed scheduled tasks for draft pull requests often not running, and one-time tasks missing from the Scheduled tasks page while they run
* \[Claude Code on the web] Fixed the full output of long commands, and files in sessions without a repository, often not opening
* \[Claude Code on the web] Fixed `/output-style` being refused in cloud and Remote Control sessions
* \[Remote Control] Fixed sessions seeming stuck while they wait for an answer that you can only give on your computer; they now say so (requires Claude Code v2.1.326 or later)
* \[Remote Control] Fixed Open in Terminal and `/teleport` sometimes giving you a command that opens an empty session
* \[Remote Control] Fixed claude.ai/code showing a cost of \$0.00 for terminal sessions, and hiding unchanged lines with no way to show them
* \[Claude Tag] Fixed an environment's setup script running again for most new Slack threads, so Claude can often start sooner
* \[Claude Tag] Fixed Claude sometimes being unable to use a channel's GitHub repositories when the environment has limited network access

**2.1.339**

December 7, 2026

**Added**

* Added Haiku 5.5 to `/model` on Bedrock, Vertex and Foundry
* Added a prompt in the terminal before a conversation continues on a different account or organization than it started on, with options to exit, change login or continue in a copy
* Added a "don't ask again" choice to the "This session belongs to another account" dialog, and `CLAUDE_CODE_DISABLE_ACCOUNT_DIALOG=1` to turn the dialog off (anthropics/claude-code#113656)
* Added Remote Control, `/background` and `/fork` to Code Mode
* Added View live output to running commands in Remote Control sessions
* Added a warning that auto mode's built-in safety check is ending, in sessions that connect to Anthropic directly or through a gateway and don't get the server-side check that replaces it
* Added a warning about what will change for hooks that edit tool input after auto mode's built-in safety check ends, for sessions that connect to Anthropic directly or through a gateway
* Mods: Added messages, tools and a `from` option to `$.model.complete` and `$.model.stream`; `from` continues a conversation from its cached prefix
* Self-hosted runner: Added a startup warning when the host config can't be copied; fix the cause before you next update
* \[VSCode] Added suggested tasks in the new look: Claude can suggest a follow-up, and one click starts it in a new session
* \[VSCode] Added Find to the chat in the new look, with Ctrl+F (Cmd+F on macOS)
* \[VSCode] Added a way for Claude to rename its session in the new look, when you ask or when the topic has clearly changed
* \[VSCode] Added forms to the new look for answering MCP servers that ask for your input
* \[VSCode] Added commands to the new look that switch to the next or previous session, and go to your next or previous prompt
* \[Claude Code on the web] Added Copy session ID to the session menu for cloud and Remote Control sessions
* \[Remote Control] Added a folder picker for new sessions at claude.ai/code, to start in a subfolder of the one `claude remote-control` runs in (requires Claude Code v2.1.334 or later)

**Changed**

* Reverted the 2.1.337 fix for repeated refused requests in cloud sessions at a usage limit, because it could make Claude start again after you pressed Stop
* Changed the binaries for every platform to be compiled ahead of time; they ignore `BUN_INSPECT` and most `BUN_OPTIONS` flags, and on Linux and macOS need a stack limit of at least 540 KB
* Linux: Changed what Claude Code needs to start: it may fail to start with `vm.overcommit_memory=2`, at some `ulimit -d` values under 7 GB, or as x64 under Rosetta with its cache on
* Changed permission prompts and questions to wait while you have an unsent message: send, clear or stash it (Ctrl+S) to answer
* Changed Remote Control to ask in the terminal before it turns on by default; admins can still turn it on with `remoteControlAtStartup` in MDM or `managed-settings.json`
* Changed how `disableRemoteControl` is read: to get Remote Control back where it's now off, remove `disableRemoteControl: true` from your settings files
* Changed auto mode to ask you in more cases, instead of refusing, when its safety check can't run: about actions, and about new hosts that sandboxed commands try to reach
* Changed edits to a plugin loaded from a local marketplace folder to ask first in default and accept edits modes
* Changed `/plugin install <name>@<marketplace>` to install at user scope right away when you type it, instead of opening the details screen
* Changed open sessions to load newly installed plugins on their own, instead of asking or waiting for `/reload-plugins`
* Changed resuming a Code Mode session where Code Mode is off: it usually moves to the ordinary tools for good instead of being refused
* Changed how HTTP hooks are sent behind a company proxy with the Bash sandbox on; list each hook's host in `sandbox.network.allowedDomains`
* Changed the question about your organization's managed settings at startup to open on "No, exit Claude Code"
* macOS: Changed computer use to require macOS 14 or later, and to refuse apps on the Claude desktop app's denied apps list
* Windows: Changed Claude Code's temp paths to long names where `%TEMP%` has a short (8.3) name; hooks and permission rules that name the short path should name the long one too
* Mods: Changed a mod's own code to run without a JIT, so heavy computation takes longer
* Self-hosted runner: Changed (breaking) `--trust-workspace false`: before you update, put the allow rules, folders (full paths), sandbox hosts and model that sessions need in the host's `settings.json`
* Self-hosted runner: Changed (breaking) how config mounted read-only from a Kubernetes ConfigMap or Secret is read: review its settings, rules, hooks and `env` before you update
* Self-hosted runner: Changed Kubernetes-mounted config: hook scripts need `defaultMode: 0755`, and a step that links or copies the config into sessions should add only the files that are absent
* Self-hosted runner: Changed how HTTP hooks are sent with `--proxy-authorization-*` and the Bash sandbox on; list each hook's host in `sandbox.network.allowedDomains`
* Self-hosted runner: Changed which variables a wrapper script must pass on: a fixed list now needs `SESSION_INGRESS_URL`, `CLAUDE_RUNNER_API_BASE_URL` and `CLAUDE_CODE_RUNNER_FORWARDER_ORIGIN`
* Removed auto mode's one-time question before its first read outside the working directories; `permissions.blockReadsOutsideWorkingDirectories` still blocks such reads
* Removed option previews and the "Chat about this" row from Claude's questions in the terminal
* \[VSCode] Changed new installs to start in the panel's new look; to go back, turn off `claudeCode.newLook` in the settings
* \[VSCode] Changed rewinding a session in the new look to continue in the same tab, with the later messages in an archived copy
* \[VSCode] Changed the Up key in the new look to keep your draft instead of replacing it with an earlier prompt
* \[VSCode] Changed the shortcut that focuses Claude to work from the terminal too. On Windows, programs in the terminal no longer receive Alt+Y
* \[VSCode] Changed `/effort` without a level to open the model picker, which has the Effort slider

**10 improvements**

* Improved subagent launches: Claude is now less likely to pick a costlier model than your session's without being asked
* Improved memory use, especially in folders with very many files, such as a home folder
* Improved Claude's multiple-choice questions: type on any option to answer in your own words, and Esc moves what you typed to the prompt
* Improved switching to auto mode during a reply when connected to Anthropic directly: fewer of its remaining edits and commands ask for approval
* Improved recovery on Vertex and Foundry when a server error cuts off a response: `claude -p` and subagents now wait between retries and retry up to the retry limit
* \[VSCode] Improved the @ file list in the new look: it now lists files outside the workspace for paths such as `@~/` and `@../`, and finds names with spaces
* \[VSCode] Improved the session list in the new look: search also finds text in messages, and the menus have Delete for sessions and Archive Sessions for groups
* \[VSCode] Improved startup: the message box of a new or reopened session appears sooner while other extensions are starting
* \[VSCode] Improved speed when Claude edits a file and then runs a command: the command often no longer waits for the editor to look for problems
* \[Claude Code on the web] Improved the error when a cloud session can't clone a GitHub repository: it can now name single sign-on, an IP allow list or a missing GitHub connection as the cause

**69 bug fixes**

* Fixed worktrees being removed although work had just been saved in them, a workflow was running in them, or the session was launched in them
* Fixed Edit rewriting every line ending in files that mix CRLF and LF
* Fixed a partly shown reply disappearing when the connection drops and Claude can't finish it
* Fixed the first message after a pause, or after resuming a session, occasionally being sent twice and counted twice toward usage
* Fixed `/btw` after a break making your next message pay for the whole conversation again; it now follows `promptCacheTtl`, not `subagentPromptCacheTtl`
* Fixed recurring scheduled tasks skipping a run after a resume or restart, and firing extra times on `*/11` and `*/55` minute schedules
* Fixed conversations not being saved on encrypted Linux home folders when the project path is long
* Fixed text that you paste, dictate or type in Japanese, Chinese or Korean at a permission prompt being lost: it now goes to your message
* Fixed Ctrl+C and Ctrl+D doing nothing at permission prompts, in MCP server forms and in `claude setup-token`: pressed twice, they now cancel or exit
* Fixed more menus, lists and forms ignoring keys and clicks just after they open, and background sessions on Windows doing the same
* Fixed a multi-line paste being sent line by line when a slow connection interrupts it
* Fixed Page Up skipping messages in a fullscreen session reopened after a compaction
* Fixed the mouse wheel scrolling lists and panels that the pointer isn't over in fullscreen
* Fixed a middle click pasting twice in fullscreen in the VS Code and JetBrains terminals on Linux
* Fixed Ctrl+B not moving a command to the background when pressed in the command's first seconds
* Fixed usage limit warnings that came too early on phones, and that never came in the terminal for Team and Enterprise members whose usage credits won't cover them
* Fixed numeric environment variables dropping a unit: `64k` now means 64000, and durations like `60s` are ignored instead of read as 60
* Fixed `~` not being expanded in some flags written with `=`, such as `--settings=~/settings.json` and `--debug-file=~/debug.log`
* Fixed `/add-dir`, `/cd` and `/export` not accepting a quoted or dragged-in path
* Fixed `CLAUDE.md` imports of Markdown files not loading when a comma or period follows, and `@agent-name` mentions being ignored when a period follows
* Fixed the external editor not opening on macOS and Linux when `$EDITOR` or `$VISUAL` contains quotes
* Fixed MCP prompt commands splitting quoted arguments, and Claude not seeing images in failed MCP tool results
* Fixed artifact updates being refused when Claude sent edits to the page together with its other files
* Fixed `/code-review` showing "Invalid tool parameters" instead of accepting its findings when one had a label that was too long
* Fixed Stop hooks receiving an earlier turn's reply in `last_assistant_message` when a turn ended with no text
* Fixed Claude not being told when a message it sent to another session on the same computer was lost because that session ended before reading it
* Fixed the desktop app's automatic "continue" after a restart, sleep or a usage limit showing as your own message on phones and claude.ai with Remote Control on
* Fixed Claude starting a reply by itself after you press Stop all tasks in a cloud session
* Remote Control: Fixed Changes and Create PR using the default branch instead of the branch the session's worktree was made from
* Remote Control: Fixed answers picked on a question card being lost when you typed the last answer as a message
* Remote Control: Fixed the goal set with `/goal` not showing when you follow a session on claude.ai/code
* Windows: Fixed `.claude.json` being replaced with default settings when it was online-only in a cloud drive and could not be read
* Windows: Fixed worktrees being refused in VS Code; they now use the main checkout's trust, auto memory and MCP servers, so servers you added in a worktree must be added again
* Fixed `claude --bg` crashing on Windows when stdin is a named pipe that nothing has connected to; `-p` now warns there, and stream-json input exits with an error
* Self-hosted runner: Fixed running sessions ending when tokens couldn't be renewed for a few minutes, and sessions failing to start on SHA-256 git repositories
* \[VSCode] Fixed most cases of Claude's edit missing from an open file, or lost at the next save, when you type in the file while Claude asks to edit it
* \[VSCode] Fixed both sides of a merge conflict being lost from the file when Claude reads it while VS Code's merge editor is open
* \[VSCode] Fixed losing queued messages when the window reloads (they come back unsent), answers you'd begun when you switch sessions, and Claude's unfinished reply when you close its tab
* \[VSCode] Fixed queued messages being lost when Claude Code stops unexpectedly, and messages staying unsent after you trust a folder
* \[VSCode] Fixed a message being lost when you stopped it while a `UserPromptSubmit` hook was running
* \[VSCode] Fixed chat tabs not coming back when the window reloads after a lost remote connection or a crash: a notification now offers to reopen them
* \[VSCode] Fixed most cases of Claude Code not starting when another extension uses the same command names
* \[VSCode] Fixed open chats failing after an update removed the version that the window was running
* \[VSCode] Fixed an error in one permission prompt or dialog making the whole chat panel unusable until a reload
* \[VSCode] Fixed typed text being lost or landing in the editor after picking a model or mode, closing the session history or opening Claude's side bar in a new window
* \[VSCode] Fixed most cases of Claude's proposed edit taking the keyboard from the file you're typing in
* \[VSCode] Fixed permission prompts ignoring clicks in their first half second, and losing words typed on them when you chose Yes or pressed Esc
* \[VSCode] Fixed a permission request showing beside another session's diff or plan
* \[VSCode] Fixed proposed diffs: accepting one change also marked others with the same text as accepted, and, in the new look, closing the tab declined the edit
* \[VSCode] Fixed replies in remote windows (SSH, WSL, dev containers) appearing only once complete; they now show as Claude writes
* \[VSCode] Fixed `localhost` links in remote windows opening the port of your own computer instead of the forwarded one
* \[VSCode] Fixed sessions missing from the session list: those that Claude moved into a worktree, and those that only got messages from other sessions
* \[VSCode] Fixed Rewind listing only the latest prompts in long sessions, and Fork and Rewind dropping a prompt's images and files
* \[VSCode] Fixed cloud sessions having no Cancel button while they load, and not showing a question that waits for your answer when you open them
* \[VSCode] Fixed Remote Control ending when the window reloads, and finished replies showing as still working for a few seconds while it's on
* \[VSCode] Fixed file links in replies opening the same-named file of another workspace folder, or saying a file was moved or deleted when it's in an agent's worktree
* \[VSCode] Fixed background agents that keep running after `/clear` filling the new chat with their steps and missing from the agent map
* \[VSCode] Fixed spreadsheet cells pasting as a picture, attached `.jsonl`, `.tf` and other text files being refused, and attached CSV files from Excel on Windows losing accented letters
* \[VSCode] Fixed the @ file menu missing files in other workspace folders, and missing files and folders when ripgrep is not installed
* \[VSCode] Fixed voice dictation stopping right after a slow press of the microphone, and losing your words if you stopped while Claude Code was starting
* \[VSCode] Fixed dictation tools and Shift+Insert inserting nothing into Claude Code in the integrated terminal on Windows
* \[VSCode] Fixed Shift+Tab sticking when Bypass permissions can't be switched on, and allow rules that auto mode turns off missing from the Permission rules dialog
* \[VSCode] Fixed long formulas and matrices in replies showing as typed code, and numbered lists showing other numbers than Claude wrote
* \[Claude Code on the web] Fixed some cloud sessions failing to start on repositories that use Git's SHA-256 object format
* \[Claude Code on the web] Fixed some cloud sessions failing to reopen when the branch they started from had been deleted; they now start on the session's own branch if it was pushed
* \[Claude Code on the web] Fixed some scheduled task runs triggered by a new pull request failing to start when the pull request couldn't yet be fetched from GitHub; the fetch is now retried
* \[Claude Code on the web] Fixed the scheduled task form offering Add cloud environment in organizations that hide Anthropic-hosted environments, where saving the new environment failed
* \[Claude Code on the web] Fixed Claude being unable to add a repository named .github to most running cloud sessions
* \[Claude Tag] Fixed members with the Claude Tag Admin permission getting "Couldn't load scheduled work" on the Activity page; they can now see, pause, resume and delete channels' scheduled tasks

**2.1.337**

December 4, 2026

**Added**

* Added `overflowY="scroll"` for a mod's pane, unbound chords in `ui.key`, a spinner for a running `Progress`, and clickable file paths in a mod's Markdown
* Added `/plugin install <git address>` in the terminal: type or paste a `git@`, `https://` or `owner/repo` address to install a plugin and use it right away
* Added picture cards for mods: in the terminal, a `Button` can hold `Box` and `Image` elements as one control
* Added `built_in` to the MCP server details that hooks receive: Claude Desktop sets it on its own servers, some of which run commands or control the computer
* Added "Run in background" for a running skill in Desktop, cloud and Remote Control sessions, except on third-party providers; `background: false` in its frontmatter keeps it in the conversation
* \[VSCode] Added a View button to the notification for a session that waits behind another one in the same panel

**Changed**

* Self-hosted runner: Changed a session re-opened with nothing to run to be released at `--release-idle-session-min` if that is sooner; a `ready_idle_sessions` metric counts such sessions
* Changed most warnings, errors and notices in the conversation to start with a ∷ mark, so they are easier to tell apart from Claude's replies
* Changed `claude plugin configure`, `claude plugin install --config` and `/plugin install` to refuse options for a plugin that your organization blocks
* Changed ← and `/background` to refuse a session that uses `CLAUDE_CODE_OAUTH_TOKEN` from your shell when your saved login belongs to another organization
* Changed number shortcuts above the prompt, such as a survey's, to ignore a digit that was pasted or recalled from history; it stays in the prompt as text
* Changed sign-in to an Enterprise Admin Console organization to keep the computer's managed allow rules and default mode, and its status line and MCP server list unless the console has its own
* Changed `claude -p` and SDK runs to end with `is_error: true` and exit 1 when auto mode could not check an action; set `CLAUDE_CODE_DISABLE_UNCHECKED_ACTIONS_ERROR=1` to opt out
* Changed `allowedMcpServers` to no longer block Claude Code's own Artifacts server; `deniedMcpServers` and your organization's Artifacts setting still do
* Changed a click that brings the terminal window to the front to also act on the tab, agent row or suggestion under the pointer, in fullscreen mode
* Changed `←` to open agent view on the first press right after you empty the prompt or move through prompt history, instead of asking for a second press
* Changed self-hosted runners to tell Anthropic's service when their host asks for another model provider, defaults to plan or accept edits mode, or bans auto mode in managed settings
* Changed dialogs to take fewer lines: text fields have no border, and the output style and theme menus are more compact
* \[VSCode] Changed proposed diffs: saving one accepts the edit with no click in it first, and its Accept and Reject icons show at once beside a Claude tab
* \[VSCode] Changed permission requests to show soon after you stop using an open menu, not up to 20 seconds later, unless a screen reader is in use
* \[VSCode] Changed `vscode://anthropic.claude-code/open` links to accept prompts over 5,000 characters again
* \[VSCode] Changed plugin installs to ask only for required options that have no default, with no restart banner after saving them
* \[VSCode] Removed the warning about reading outside the project from permission cards for reads and searches in the new look

**12 improvements**

* Improved memory use of terminal, desktop app and VS Code sessions and of `claude -p`
* Improved auto mode on gateways, cloud providers and self-hosted runners: when its safety check is refused or may be blocked, Claude or the session's error says so and who can fix it
* Improved detection of streamed replies damaged on the way, so fewer tool calls run on incomplete input
* Improved MCP tool calls after compaction on third-party providers or with telemetry or feature flags turned off: Claude now knows which tools it had loaded and can load them again
* Improved the file shown when you click a path: it scrolls to the end, ctrl+x tab lets you scroll and close it by keyboard, and paths in replies are underlined only where it can open
* Improved mod panes: tabs keep their scroll place, tabs that don't fit are counted (`+5 more`), and PgUp and PgDn scroll while a text field has focus
* Improved plugins installed by `claude plugin install` in another terminal or by a SessionStart hook: an open session can now load them without `/reload-plugins`
* Improved key hints in many dialogs: one order and wording, and the first Ctrl+C says what a second one does
* Improved auto mode to read a short reply such as "yes" together with Claude's question in more sessions, including Remote Control and Team and Enterprise cloud sessions
* Improved the spacing and wording of permission prompts: shorter for shell commands and plan mode, with the command set apart
* Improved memory use in long fullscreen sessions where Code Mode scripts make many MCP calls
* \[VSCode] Improved the new look: the sessions view follows VS Code's own lists with New session and New group in its title bar, and most tool text opens in an editor only from "Open in editor"

**85 bug fixes**

* Fixed more cases of Claude and artifact publish prompts calling an artifact private when other people can open it
* Fixed Claude losing the git branch and status after a compaction in folders where `git status` is slow
* Fixed multi-line commands copied from Claude's replies with their left margin not running correctly when pasted in shell mode
* Fixed a long pasted `!` command running twice after pasting it again to expand it
* Fixed a freeze when a long diff with tabs or thousands of small hunks was shown with syntax highlighting off
* Fixed background sessions being restarted with "Session not responding" when they were only slow to start
* Fixed worktree sessions and subagents refusing commands that name a path or branch such as `tests/eval` or `x/source`
* Fixed `/loop` and other session-only scheduled tasks running twice after forking a session that is still open
* Self-hosted runner: Fixed a resumed session getting no branch when git refuses its pushed branch under `--push-outcome-on-release`, unless the local branch has unpushed commits
* Fixed empty Remote Control sessions staying in the session list after Claude Code was killed before the first prompt
* Fixed session names splitting Persian, Urdu or Hindi words and joined emoji at a zero-width joiner or non-joiner
* Fixed cloud and self-hosted sessions telling Claude a workflow was lost after a restart, when it could be resumed without rerunning its finished agents
* Fixed an in-process teammate's spinner showing the lead's effort, and its compaction between turns running at the lead's effort, when the teammate has its own level
* Fixed `/diff` showing "No diff content" instead of file changes when git's `color.ui` or `color.diff` is `always`
* Fixed voice dictation staying on while the external editor (Ctrl+G) was open or Claude Code was suspended (Ctrl+Z)
* Fixed launches stopping when `--allowedTools` or `--tools` held an old tool name or a bare `*`, and the resume command printed at exit being refused for some lists (regression in 2.1.333)
* Fixed cloud sessions at a usage limit sending a refused request for every new notification
* Fixed background sessions attached from Terminal.app triggering a macOS prompt to control Terminal when they send a notification
* Fixed messages being refused after `/login` to the Amazon Bedrock proxy of an organization managed in Anthropic's Enterprise Admin Console: Claude Code can now restart into the conversation
* Fixed a case of `claude auth login` losing the new sign-in after a slow token renewal
* Fixed computer use on macOS failing to type multi-line text that ends in a newline
* Fixed `/feedback`, `/bug` and `/share` staying on "Submitting report…" and losing what you typed when the report couldn't be built
* Windows: Fixed long Bash commands being cut short in Git Bash, and improved error notes and `cd` into temp folders, on Bedrock, Vertex, Foundry, gateway sign-ins, and with telemetry off
* Fixed background subagents that had stopped to wait on a Monitor watch not waking in the terminal when the watch ended
* Fixed signing in to an MCP server from VS Code, Claude Desktop or Remote Control deleting a still-working sign-in that another session had stored
* Fixed Claude Code refusing to send emails, messages and calendar invites through MCP tools when they included your email address and a link to the SEC's website
* Fixed Claude not recognizing attached files by name in cloud sessions when the name has non-English letters, such as 報告.txt
* Fixed `/feedback` ignoring clicks on its answers, offering to send a transcript that is too large, and not saying when one you chose was left out
* Fixed read-only helper processes of the IDE extensions and the desktop app showing up as sessions in `/list-agents` and `claude agents` and accepting messages that nobody read
* Fixed commands on Windows sometimes outliving Claude Code when it exits on a heavily loaded machine
* Fixed some menus, dialogs and surveys ignoring keys pressed just after they open
* Fixed messages from before a compaction disappearing in fullscreen mode after returning from the agents view, using `/tui` or resuming a session
* Fixed `/code-review` skipping some REVIEW.md rules: past 150,000 bytes, in folders with brackets or parentheses in their name, and sometimes in every folder of a large repository
* Fixed `/plugin help` closing without leaving its list of commands on screen
* Fixed clicks in fullscreen mode being ignored just after a tab, link, suggestion or agent row appears, or after you press "N more" in a list
* Fixed `/plugin tag` hanging on "Preparing the tag…" after an unexpected error, and drawing parts of its report as Markdown
* Fixed Enable, Disable and Clear authentication in `/mcp` and `/plugin` going wrong when the MCP server had changed since the screen was drawn
* Fixed `/desktop` exiting and losing the conversation when transcript saving is off; it also names the launch flags that Claude Desktop won't use
* Fixed teleporting a Remote Control session opening an empty session instead of saying that there is nothing to copy
* Fixed conversations being lost at exit when `claude` ran in a terminal opened by another Claude Code session
* Fixed read-only side chats in the desktop app's Code tab telling Claude that CLAUDE.md and rules files were no longer present
* Fixed the `/plugin` usage page leaving out a plugin's skills: it now lists them and counts their context cost as the skill listing does
* Fixed skills from MCP servers (beta) disappearing when the server rate-limited a second request for them at startup
* Fixed a background session running a turn again after a restart when the turn had been cancelled before Claude's reply began
* Fixed the Artifact tool's login error behind an LLM gateway telling people to unset the credential their session needs
* Fixed computer use on a Mac selecting all the text instead of pasting, copying or saving when a Korean, Russian or similar keyboard is on
* Fixed Ctrl+R starting a prompt history search behind an open slash-command screen while Claude is working, outside fullscreen mode
* Fixed the "Claude is waiting for your input" notification firing while a background subagent waits on its own command or monitor (anthropics/claude-code#98373)
* Fixed cloud sessions losing the messages since the last compaction when an earlier message ran again after a restart
* Fixed conversations failing on every message when the API rejected the advisor's model; the request now retries without the advisor
* Fixed newly built artifact pages that log timed entries, such as doses or feeds, saving the time the page loaded instead of the time of the entry; pages built earlier still do
* Fixed `--model default` failing on Amazon Bedrock (Mantle) in headless runs when the newest Opus model is not enabled
* Fixed the diff of an edit in cloud and `claude remote-control` sessions showing another file's changes when the file name holds brackets or a star
* Fixed missing terminal titles with `CLAUDE_CODE_DISABLE_NONESSENTIAL_TRAFFIC` set: each takes a model request, and `CLAUDE_CODE_DISABLE_TERMINAL_TITLE` stops them (anthropics/claude-code#106307)
* Fixed Claude Code in a VS Code terminal staying disconnected from the editor after a window reload, and no longer hearing of new editor errors after a reload or `/clear`
* Fixed Ctrl+C twice exiting Claude Code from the thinking mode picker instead of closing the picker
* Fixed auto mode refusing actions in VS Code, the desktop app's Code tab and background agents when its safety check can't run: Claude now asks you to approve most of them
* Fixed missing spend limit warnings, and the missing limit in `/usage`, for people who sign in to the Claude apps gateway of an Enterprise Admin Console organization
* Fixed voice dictation falling back to English when the language setting includes a region, such as "Português (Brasil)" or "Brazilian Portuguese"
* Fixed `/plugin` not telling you when turning off computer use could not be saved
* Fixed removing a marketplace in `/plugin` turning off its plugins when the removal was refused, or uninstalling a plugin that the confirmation didn't list
* Fixed a press, typed text or pick on a mod's button, link, field or list being lost when a hook was still running and the mod redrew
* Fixed clicking a file path in a reply showing "File could not be read" after Claude had changed folder
* Fixed many cases of later messages being blocked because an earlier one in the conversation was flagged
* Fixed a crash when giving up a search in the transcript view (`ctrl+o`) that began deep in a long message
* Fixed transcript search in fullscreen mode sometimes reporting a match without scrolling to it
* \[VSCode] Fixed the session survey losing a typed note, and thanking you for it, when sending fails
* \[VSCode] Fixed many cases of permission cards, the message box, diff icons and dialogs such as MCP servers and Manage plugins ignoring a key or a click
* \[VSCode] Fixed ordinary text showing as codes or marked as unusual in command output, diffs and permission cards: colors, `wsl.exe` text, line breaks and, in the new look, tabs and curly quotes
* \[VSCode] Fixed typing not reaching the message box after a tab switch in a remote window and, in the new look, after closing a menu while Claude works or a quick return from Open diff
* \[VSCode] Fixed saved sessions being hidden in folders you chose not to trust, and crash errors leaving out the end of the log
* \[VSCode] Fixed "Loading…" staying for seconds in some sessions after moving or reloading a busy chat panel, and made the session list load sooner while VS Code starts on a busy machine
* \[VSCode] Fixed parts of the panel missing in some sessions, mostly in the new look: tool rows, link tooltips, a stopped command's output and background agents' steps
* \[VSCode] Fixed voice dictation leaving the microphone on after a quick stop and restart with SoX or arecord, and its button missing from the first window on some Macs
* \[VSCode] Fixed Escape doing nothing in a question's "Other" field, and edit cards not saying when you changed the edit in its diff tab
* \[VSCode] Fixed errors about a missing sign-in to your organization's gateway suggesting `/login`, which doesn't start it in the panel, and added "Try again" when organization settings can't load
* \[VSCode] Fixed the cursor jumping to the start of an unsent message after replying to a permission prompt, clicking in the conversation, using Find or closing a dialog
* \[VSCode] Fixed a chat in an editor tab sending old line numbers for a selection after an edit had moved the selected lines
* \[VSCode] Fixed most cases of being signed out on Windows after reloading or closing a window or tab while the login was being renewed
* \[VSCode] Fixed screen readers missing a waiting prompt when you return to its session, or a reply sent while a saved session loads, and VoiceOver leaving the panel after some links are pressed
* \[VSCode] Fixed a blank chat showing while a cloud session opened from the side bar loads
* \[VSCode] Fixed file searches piling up and keeping the CPU busy after typing in the @ menu when ripgrep is missing or times out
* \[VSCode] Fixed diagrams with code, addresses or brackets in a label showing their source in the new look
* \[VSCode] Fixed the last character of a message being lost on Windows when Enter follows a dead key, such as the quote on the US International keyboard
* \[VSCode] Fixed sessions jumping to the top of the session list when you click them

**2.1.336**

December 3, 2026

**Added**

* Added hooks and a status line to the settings that Claude Code applies from an organization managed in Anthropic's Enterprise Admin Console, including hooks already saved in the console
* Added support for a base URL on Amazon Bedrock, Mantle, Google Cloud's Agent Platform and Microsoft Foundry connections in organizations managed in Anthropic's Enterprise Admin Console
* Added identity provider sign-in for an Amazon Bedrock proxy in Enterprise Admin Console organizations: run `/login`, once an admin has registered the `/gateway-sign-in/callback` address
* Added rows to `/status` for organizations managed in Anthropic's Enterprise Admin Console: the AWS profile they chose, and how their sign-in relates to your own `ANTHROPIC_BASE_URL`
* Added answering an in-process agent teammate's permission prompt from Remote Control
* Added search to the command lists in `/help`, and changed search fields to one line instead of a box
* Added clickable file names and labelled links in Claude Code Desktop's terminal (macOS and Linux)
* Added for mods: `$.process.open` to hold a long-lived child process, and `view.isScrolledBack` to tell when the fullscreen transcript is scrolled away from the bottom
* Added a `claude plugin validate` warning for a plugin with files in its `bin/` folder, which claude.ai refuses; `--strict` now fails on such a plugin
* Added a line that says when automatic compaction gives up
* Added the time you last opened each artifact to the Artifact tool's list, so Claude can find what you opened recently
* Added `CLAUDE_CODE_RETRY_WATCHDOG_MAX_SUBAGENT_MODEL_LIMIT_WAIT_MS` so unattended retry mode can end a subagent's wait at some usage limits instead of sleeping until they reset
* Added `BASH_DEFAULT_BACKGROUND_TIMEOUT_MS` to lengthen the default time limit of background shell commands in Agent SDK and cloud sessions, leaving foreground timeouts alone
* Added the `allowedAdminConsoleOrgUUIDs` managed setting: it applies an Enterprise Admin Console organization's settings after sign-in and, unlike `forceLoginOrgUUID`, still allows API keys and tokens
* \[VSCode] Added a "Try again" button to the sign-in screen's error box, which checks again whether Claude Code starts and who is signed in
* \[VSCode] Added a "Request" control to MCP tool rows in the new look that shows what Claude asked the server
* \[VSCode] Added an "Open in editor" button to the image preview in the new look, to see a screenshot at full size in an editor tab
* \[VSCode] Added a "Sign in again" link to the error shown after your organization's sign-in has ended

**Changed**

* Updated the bundled dataviz skill to mark charts drawn from made-up values as simulated on the chart itself, and to keep a bar's end label to one number
* Updated computer use on macOS to newer safety rules, so more clicks are refused and some apps are view only
* Changed Amazon Bedrock connections in AWS GovCloud with no base URL to use the FIPS endpoints, in organizations managed in Anthropic's Enterprise Admin Console
* Changed managed hooks, managed MCP servers and credential helpers to no longer get an `ANTHROPIC_BASE_URL` that an Enterprise Admin Console organization sets
* Changed Claude-drafted feedback to be offered less often for mistakes that cost you nothing
* Changed answering No at the startup `--add-dir` trust prompt to start the session without that directory in most cases instead of exiting; Esc still exits
* Changed auto mode to review more Bash and PowerShell commands
* Changed `/model` to leave out retired models, except the one in use
* Windows: Changed 2.1.335's long-command, path-hint and working-folder Bash fixes to also apply on Team, Enterprise and API keys; `disableWindowsBashCommandSplit` turns off the command split
* \[VSCode] Changed open chats to restart after a sign-in to an Enterprise Admin Console organization without waiting for background tasks; a notice names the tasks that stopped
* \[VSCode] Changed the panel to wait for Claude Code's sign-in check: with an API key the sign-in screen no longer shows first; signed out, the chat view shows until the check answers
* \[VSCode] Changed archived local sessions to return to the session list when you send a message in them
* \[VSCode] Changed the "allow all edits" answer on permission prompts to say that it also allows deletes
* \[VSCode] Changed chat tabs: a diff's Accept and Reject icons and commands work after a click into the diff, and Ctrl/Cmd+W in the chat closes the chat
* \[VSCode] Changed voice dictation to be unavailable while `CLAUDE_CODE_DISABLE_NONESSENTIAL_TRAFFIC` is set
* \[VSCode] Changed cloud sessions: with `CLAUDE_CODE_DISABLE_NONESSENTIAL_TRAFFIC` set they can be refused once a chat has started; open them on claude.ai/code
* \[VSCode] Changed the trash icon on each change in a proposed diff to a chevron that folds the bar, which the gutter icon unfolds again
* \[VSCode] Changed a click on a thinking block in the new look to open only that block; Ctrl+O opens or closes all
* \[VSCode] Changed the Claude button and status bar item to go back to your last session tab instead of opening another empty tab; the button on a Claude tab starts a new session
* \[VSCode] Changed the plan title in the new look to bring back the plan tab, with comments while the plan waits for approval

**30 improvements**

* Improved memory use in resumed terminal sessions, sessions with many MCP servers or Remote Control on, longer `claude -p` and Agent SDK sessions, compacted conversations and `/usage`
* Improved Glob speed in large repositories: a pattern that names a folder, such as `src/**/*.ts`, now searches only that folder
* Improved `/plugin` to stop offering Configure options for plugin options whose one choice is already the default, unless the plugin has command hooks
* Improved WebFetch to give up after 30 seconds with no data from a site, instead of a minute or more. Set `CLAUDE_CODE_WEBFETCH_SILENCE_MS` to change the limit (0 turns it off)
* \[VSCode] Improved tool rows in the new look: Chrome and GitHub calls say what they act on, review findings show as a list, many long failed runs show their first failure, and edits show more counts
* \[VSCode] Improved the new look: permission cards ask in plain words, question cards count answers, dialogs lead with what matters, and an empty session list offers Clear filter when a filter hides it
* \[VSCode] Improved agents: the agent map keeps workflow and MCP task names if a plugin draws tool rows, clocks count hours, and in the new look cards read plainer and permission prompts name the agent
* \[VSCode] Improved replies in the new look: bold and code marks flash less as the first paragraph arrives, a retry after a server error says so, and arrows cover fewer group names in diagrams
* \[VSCode] Improved Manage plugins: a failed marketplace add shows the source, load errors say where to look, and in the new look installed plugins have a switch and one menu and say when a server fails
* \[VSCode] Improved the message box's menus: the @browser list says when it's looking for tabs and points to `/chrome`, and in the new look menus show hints, matched names and tab titles
* \[VSCode] Improved the MCP dialogs: a plain command line pasted into Command is split, a claude.ai connector's sign-in says how it ends, and in the new look a server's page shows its scope and address
* \[VSCode] Improved the error banner of a failed start: Try again shows after more failures, the error names the fix for a missing program or wrapper, and the keyboard returns to the message box
* \[VSCode] Improved dialogs in the new look: Rewind's list wraps, Memory says what its switch does, and Add server, Add hook and the hook form's buttons stay in view
* \[VSCode] Improved the Learn Claude Code checklist: no outdated pictures and shorter rows in narrow panels in the new look, and the right message after an edit of a CLAUDE.md
* \[VSCode] Improved several notices and error banners in the new look: they lead with the cause, a refused start offers Try again where it can help, and pressing Stop during a start is a plain warning
* \[VSCode] Improved the Slash commands dialog in the new look: each command says what it does, `/skills` lists skills first, and `/help` opens it
* \[VSCode] Improved screen reader support: "Ready for your input." no longer cuts off Claude's last reply in VoiceOver, and the new look stops saying an agent's state twice
* \[VSCode] Improved chats opened from the session list: edits open in a diff tab again where there is room beside the chat
* \[VSCode] Improved how fast chats with very long turns open, and how fast permission prompts for very long commands show, in the new look
* \[VSCode] Improved how fast chats start and answer first on busy Windows machines and on slow or network folders, and the model name and command list wait less for Claude Code to start
* \[VSCode] Improved CPU use of the panel while Claude works in long sessions and, in the old look, while a permission or question card waits for an answer
* \[VSCode] Improved start-up on slower machines by starting a second Claude process less often, and, from the next update on, the first start after an extension update on macOS 14 and later
* \[VSCode] Improved Grep and Glob rows in the new look: found files open as links under the row, and counts say what they count
* \[VSCode] Improved permission prompts to warn before a worktree removal discards work
* \[VSCode] Improved Open diff in the new look to show a finished edit in the diff editor with the whole file
* \[VSCode] Improved streaming in the new look: finished list items now show while a long list arrives instead of all at once
* \[VSCode] Improved narrow panels in the new look: long table cells show under their row, and permission prompts no longer flicker
* \[Claude Code on the web] Improved Outputs: a Show earlier files button looks for older files in long cloud and Remote Control sessions, and published artifacts appear above files
* \[Claude Code on the web] Improved cloud and Remote Control sessions showing "Some messages may be missing": the page now usually keeps trying to load them without a click
* \[Claude Code on the web] Improved editing a scheduled task's GitHub trigger: its repository menu now lists the task's own repositories first, replacing a second menu that could appear below it

**114 bug fixes**

* Fixed a freeze when an edit or overwrite changed thousands of lines; very long diffs now show their line counts, and ctrl+o shows the whole diff
* Fixed exiting a worktree session hanging on a blank prompt for up to 10 minutes when git was slow or stuck
* Fixed subagents and `/clear` each waiting 30 seconds before their first request in folders where `git status` is very slow
* Fixed a delay of up to 25 seconds before tools appear from HTTP MCP servers whose change-notification stream is never acknowledged (anthropics/claude-code#91414)
* Fixed a background session repeating work after a restart: a turn you stopped with Esc, a prompt you took back with Esc, or a turn that ended on purpose, such as a `/goal` at its Stop-hook limit
* Windows: Fixed a script and the programs it ran, such as a running `rm`, going on after a Bash command was stopped
* Fixed Remote Control on a slow connection never receiving a large message, such as one with pictures, or anything sent after it
* Fixed WebFetch reporting a domain as blocked when a proxy answered the domain safety check with its own page
* Fixed a freeze of several seconds when Claude saved hundreds of artifact database documents to files
* Fixed `/plugin` showing no error when a plugin's MCP servers file can't be loaded (for example, one saved with a byte-order mark) or one of its server entries is invalid
* Fixed `claude plugin update` failing for GitHub plugins where SSH isn't set up: it now falls back to HTTPS (anthropics/claude-code#103638)
* Fixed idle Remote Control sessions moving to the top of session lists as just used when Claude Code exited
* Fixed a message stopped right after sending sometimes being lost from cloud and SDK sessions
* Remote Control: Fixed `SessionStart` hook titles not showing on claude.ai and mobile for new `claude remote-control` sessions
* Fixed errors, `/voice`, the notice by the prompt and `claude agents` wrongly suggesting `/login` in organizations managed in Anthropic's Enterprise Admin Console
* Fixed `/setup-bedrock` failing to verify a profile or key pair when `AWS_BEARER_TOKEN_BEDROCK` is set but empty
* Fixed old tool results staying in memory after `/clear`, and after compaction outside fullscreen
* Fixed first-run setup asking for a sign-in again after `claude auth login` to an organization managed in Anthropic's Enterprise Admin Console
* Fixed managed settings' OpenTelemetry metric temporality being ignored when Anthropic's Enterprise Admin Console sets the telemetry collector
* Fixed a permission prompt from an in-process teammate staying open after the teammate was stopped
* Fixed a file that is attached again in Remote Control or a cloud session overwriting a copy that Claude had edited
* Fixed a resumed conversation sometimes missing its last messages after a crash or kill in Anthropic API sessions with no feature flags loaded, such as with telemetry off
* Windows: Fixed an endless loop in Claude Desktop's Code sessions that filled up memory within hours when `%LOCALAPPDATA%\Temp\claude` is a junction or symlink (anthropics/claude-code#95489)
* Remote Control: Fixed `/btw` side questions from a connected app getting no answer until a turn had finished, such as after `--resume` or `/clear`
* Fixed a certificate error during sign-in through your organization's identity provider being reported as a network problem
* Fixed `claude plugin eval` scoring a plugin that managed settings require without loading it; the plugin now loads, or the case fails with an error
* Fixed one cause of background sessions on macOS losing folder access after updates
* Fixed a forked subagent being unable to read web pages after it loaded the `claude-api` skill
* Fixed Team and Enterprise members not being warned in the terminal when they get close to their monthly spend limit
* Fixed the usage limit message repeating each time a background agent or workflow finished while the session was at its limit
* Fixed new cloud scheduled tasks made with `/schedule` moving an hour when daylight saving starts or ends
* Fixed cloud sessions with very long histories being restarted repeatedly while they resumed
* Fixed a case where a resumed session on macOS found its scratchpad files gone
* Fixed shortened command output sometimes ending in part of a color code, such as `[38;2;105;120`, shown as text
* Fixed vim mode's ciw and ciW doing nothing on an empty prompt, so the text typed next ran as vim commands
* Fixed opening a session from the agents view changing the terminal title when `CLAUDE_CODE_DISABLE_TERMINAL_TITLE` is set
* Fixed a rare case where a session stopped answering prompts without showing an error (regression in 2.1.335)
* Fixed the status line's `used_percentage` and `remaining_percentage` to count against the auto-compact window, like `/context`; for the full window, use `total_input_tokens / context_window_size`
* Fixed `/install-github-app` putting quotation marks around its commit messages
* Windows: Fixed shell commands being refused in a folder that is a junction onto a volume with no drive letter
* Fixed Stop not ending a turn while Claude was still loading some built-in skills
* Fixed Claude Code freezing while it removes a large worktree on Windows, or one with a very large folder on macOS
* Fixed most cases of cloud sessions being stopped mid-turn while a mod's tool made many short tool calls in a row
* Fixed `/passes` and the guest pass notice showing the wrong number of used and remaining passes, and the notice appearing with none left
* Fixed `claude plugin update` saying a plugin was at the latest version when its marketplace couldn't be refreshed
* Fixed one-shot `claude -p` runs started inside a Desktop, cloud or Remote Control session waiting on a background status request before finishing
* Fixed your own mods from a marketplace URL with a query not loading in untrusted VS Code folders
* Fixed `claude -p` waiting up to 30 seconds at exit when a plugin's npm registry refuses connections or can't be resolved
* Fixed managed `OTEL_RESOURCE_INCLUDE_HOST=0` being ignored in some sessions started by the Claude desktop app
* Fixed the one-time auto-compact prompt coming back at each launch when `~/.claude.json` is read-only or reset between runs, and needing an answer in every terminal when several start together
* Fixed computer use in the desktop app often taking an extra step before Claude could ask to use an app
* Fixed `claude -p --resume` and `--continue` failing when the session's saved name in its file isn't text
* Fixed a finished tool call running again when its permission answer was repeated in a session whose transcript is over 5 MB
* Fixed messages waiting several seconds to start when a file that Claude had edited was on a slow or network drive, or was large and changed outside Claude Code
* Fixed messages and tool results missing on claude.ai and mobile in Remote Control and cloud sessions when an upload was rejected: it is now sent again in smaller parts, leaving out oversized content
* Fixed typed `/mcp__server__prompt` commands going out as plain text in headless sessions while the server was still connecting
* Fixed `/status` listing a computer's managed settings as skipped when they partly apply beside an organization's settings from Anthropic's Enterprise Admin Console
* Fixed computer use asking people to install Claude in Chrome for websites when Claude has another browser
* Fixed CLAUDE.md edits being missed by the next message after a `/btw` asked right after resuming in VS Code or Desktop
* Fixed `/plugin install`, `/plugin list` and `claude plugin list` saying that a plugin couldn't load when only part of it didn't load
* Fixed fullscreen mode sometimes needing a second click on buttons and on links that mods draw
* Fixed the `/claude-api` skill to say that a request failing the history-editing check might or might not return a 400, instead of tying it to the account's creation date
* Fixed a command continuing to run in the background after being reported as stopped when Stop or Esc came right after Send now
* Fixed `claude -p` from the sandboxed Bash tool being refused or delayed for an organization managed in Anthropic's Enterprise Admin Console whose settings run commands
* Fixed skills with `disable-model-invocation: true` being refused in the terminal when you ask for them in a message sent while Claude is working
* Fixed a plugin's hooks sometimes being dropped after `/reload-plugins`
* Fixed Claude often asking you to approve commands such as `npm install` that could not work because managed settings give the sandbox no network access
* \[VSCode] Fixed many commands on Windows continuing to run, and sometimes running twice, after a reload, extension restart, quit or closed tab in the middle of a response
* \[VSCode] Fixed the sign-in screen opening for most missing or refused credentials in Enterprise Admin Console organizations with your own `ANTHROPIC_BASE_URL`
* \[VSCode] Fixed long URLs and paths cut off in the plan preview, Rewind's Cancel button in the new look, and the "Folder trusted" notification, which also promised lasting trust for the home folder
* \[VSCode] Fixed the prompt that asks before Claude runs notebook code closing, and refusing the run, when you click elsewhere
* \[VSCode] Fixed an earlier conversation losing its saved permission mode when `/clear` was the first message after a reload
* \[VSCode] Fixed Alt+K and the focus shortcut attaching no file when several folders are open
* \[VSCode] Fixed Manage plugins showing a newly added MCP server as not loaded after a plugin update
* \[VSCode] Fixed waiting agents pointing at the wrong permission request: all of them at one request, or a card in the agent map at a prompt that held another request
* \[VSCode] Fixed the Sandbox dialog saying that every command runs in the sandbox while it is off, and the Hooks dialog saying "Saved" after a hook was removed
* \[VSCode] Fixed the plan tab still saying "Ready for review" and offering comments after the plan was turned down
* \[VSCode] Fixed Focus view hiding a chart that Claude drew
* \[VSCode] Fixed dialogs: text typed in `/feedback` comes back after Escape or the X, Export says that compacted turns are left out, and Status no longer counts the extension's own MCP server
* \[VSCode] Fixed the open file or selection missing from the next message after one that was never sent, such as in an untrusted folder or after a failed start
* \[VSCode] Fixed cloud session errors staying over other sessions, and cloud sessions opening a blank tab without an error
* \[VSCode] Fixed a running command's output disappearing in most cases when you stop it in the new look
* \[VSCode] Fixed a closed 5-hour or weekly limit warning coming back in every new session while usage credits are off
* \[VSCode] Fixed Rewind saying the code had not changed after commands or agents changed it; its warning now says that files can be deleted, and its choices read more plainly
* \[VSCode] Fixed the Consumer Terms notification coming back by itself after it was closed, and appearing over the choices in the terminal that asks about the terms
* \[VSCode] Fixed a queued message looking sent, and missing status messages, in a session that was refused for folder trust
* \[VSCode] Fixed `vscode://anthropic.claude-code/open` links to an unknown session opening an empty session without saying so
* \[VSCode] Fixed the model button and menu naming the earlier model after `/model` switched to a model ID that is not in the list
* \[VSCode] Fixed dictated messages: one was lost when its tab closed within a second of Send, and one could take a later editor selection while it waited for the last words, with Escape not stopping it
* \[VSCode] Fixed the panel crashing in the new look when returning to a session that waits for a permission or an answer
* \[VSCode] Fixed a Claude tab after an extension restart: messages and answers were lost for several seconds after picking it, and reopening it cut off typing in a file or terminal
* \[VSCode] Fixed Claude tabs staying unresponsive after adding a folder to the workspace or saving the workspace; a tab with unsent text, a queued message or side questions still needs a reload
* \[VSCode] Fixed the diff tab taking the keyboard when the chat is in a tab: keys went into a proposed edit after Quick Open or a terminal toggle, and the diff opened over the file you were typing in
* \[VSCode] Fixed a word typed with an input method right after closing the mode or model menu changing the mode or model, or answering a permission request, in the new look
* \[VSCode] Fixed a second chat's edit of the same file declining the first chat's request, and a new edit showing old text after a reload when you had typed in the earlier diff
* \[VSCode] Fixed the panel crashing when reopening a session that ends on a question without options, or when Claude sends a malformed to-do list in Focus view
* \[VSCode] Fixed Claude being told that you changed an edit that you approved as it was, on lines with Unicode direction marks
* \[VSCode] Fixed voice dictation showing no error for some accounts when the speech service could not be reached before you stopped
* \[VSCode] Fixed a chat in an editor tab keeping a selection after an edit had replaced the selected text
* \[VSCode] Fixed many faults when VS Code runs in a browser, such as Safari copies taking hidden text and, in the new look, Safari freezing at a theme change and edits to a card's command going wrong
* \[VSCode] Fixed the result of `/code-review` and other skills that run in a sub-agent disappearing after a reload, and in the new look the answers of other typed commands
* \[VSCode] Fixed a session left through a tab's history opening blocked as "still open somewhere else"; an idle tab that still runs it now switches back to it
* \[VSCode] Fixed a chat that had failed to start keeping its error after you signed in again
* \[VSCode] Fixed an empty Claude Code side bar in the first window of a new profile when VS Code's AI features are turned off
* \[VSCode] Fixed a reply disappearing from the chat when the message was sent while a reopened session was still loading
* \[VSCode] Fixed `/btw` using usage credits before you agreed to it after a resume
* \[VSCode] Fixed the auto-compact notice staying in other open sessions after it was closed or answered in one, and limited an ignored notice to three sessions
* \[VSCode] Fixed typed text being lost when an edit's diff opened over the plan tab
* \[VSCode] Fixed most cases of being signed out on macOS and Linux after reloading or closing a window or tab while the login was being renewed
* \[VSCode] Fixed the command permission card asking "Run outside sandbox?" when no sandbox is turned on
* \[VSCode] Fixed the panel staying on its sign-in screen for members of an organization managed in Anthropic's Enterprise Admin Console that connects through its own gateway
* \[VSCode] Fixed a diff opened from an edit, and Quote and Side question, ignoring clicks just after they appear, in the new look
* \[Claude Code on the web] Fixed a cloud session's Changes pane showing only Claude's edits, or an error, when the branch name contains #; it now shows the changes pushed to the branch
* \[Claude Code on the web] Fixed most cases of messages you rewound coming back after you reload a cloud session, when you had sent them while Claude was working

**2.1.335**

December 3, 2026

**Added**

* Added `claude mcp add --web` to add a remote MCP server as a claude.ai connector from your terminal, on paid plans
* Added Tab completion for `/model`, `/effort`, `/mcp`, `/advisor`, `/tui` and `/color` arguments; in these and the `/plugin` and `/config` menus, Enter runs what you typed unless you arrow to a row
* Added click to view: in fullscreen outside VS Code, in a git repository and a window 110 columns or wider, click a file path in a reply or tool row to see the file beside the chat, at the line named
* Added support for cloud sessions loading the plugins and mods in a repository's `.claude/skills`; a hook that reaches out of its plugin's folder with `../` fails there and can block shell commands
* Added a way to finish signing in to your organization's gateway through its identity provider from `/login`, over SSH or on Linux with no display
* Linux: Added `/desktop` and `claude --desktop` on Linux desktops
* Added `/claude-api harness-audit` to find agent harness code written for older models (loop limits, sub-agents, context management, injected reminders, session-start code) and propose fixes as a diff
* Added support for mods calling `on()` inside their `session.start` hook, so hooks can be registered based on a fetch or MCP call
* Added `source` and `via` to the `session.stop` mod event, saying who sent the Stop and how it arrived
* Added `requiredByOrganization` to `claude plugin list --json` for plugins your organization requires
* Added an `Interrupt` hook event that fires when a turn is interrupted and says whether a person, another session or the system stopped it
* Added `/access` to view the verification programs your claude.ai account is in, such as the Cyber Verification Program
* Windows: Added the `disableWindowsBashCommandSplit` managed setting: on Pro and Max, `true` keeps Bash commands in one argument for tools matching command lines; long ones may fail (v2.1.319 or later)
* \[VSCode] Added a Switch model button in the new look under a reply that failed because the model is unavailable
* \[VSCode] Added the `claudeCode.openSessionsInActiveGroup` setting to open sessions from the session list in the active editor group instead of a new one
* \[VSCode] Added a Reload window button to the "Something went wrong" page

**Changed**

* Updated computer use on macOS to newer safety rules, so more actions are refused and more apps have less access
* Updated the `/claude-api managed-agents-onboard` Bug hunter template to run at most 20 agents at once, matching the Claude Console
* Updated the `/claude-api` skill with the SDKs' error codes and stream errors, simplified its retry guidance, and fixed its rate limit header names and C# exception classes
* Changed Claude Code in an organization managed in Anthropic's Enterprise Admin Console to stop local MCP servers when "Allow local MCP servers" is off, unless an admin's allowlist names them
* Changed the managed settings approval dialog to stop showing when an organization only enables a plugin
* Changed computer use approvals to end after 2 hours without computer use (30 minutes for the clipboard and system shortcuts), and always 24 hours after you approve
* Changed turning on computer use in `/mcp` on macOS to ask first in a dialog with its warnings; people who already have it on aren't asked
* Changed Claude Code to treat ssh.bitbucket.org as Bitbucket Cloud: sessions name bitbucket.org as their source, `--teleport` matches them, and OpenTelemetry repository attributes report bitbucket.org
* Self-hosted runner: Changed `--git-ssh-rewrite ssh.bitbucket.org` to also cover bitbucket.org sources, so its key needs access to those repositories; update runners before users' CLIs update
* Changed subagent progress summaries in terminal sessions on Amazon Bedrock (Mantle) and Claude Platform on AWS to use far fewer tokens by writing them from short notes
* Changed Read's PDF page images: hooks and scripts should read them while the call and the `PostToolUse` hooks it waits for run, not later
* Changed the Telemetry row of `/status` to say what the session is set to send to your organization's collector, since it can't tell whether the data arrived
* Changed how `ssh.bitbucket.org` and `altssh.bitbucket.org` sources are sent: update self-hosted runners whose `--git-ssh-rewrite` lists only those hosts before users' CLIs do, or they clone over https
* Changed `/mcp enable` and `/mcp disable` with no server name in the terminal to open the MCP screen; type `all` to change every server
* Changed Bedrock and Mantle requests for a main model that is the small fast model under another spelling to use your main AWS region, not `ANTHROPIC_SMALL_FAST_MODEL_AWS_REGION`
* Changed plugins fetched during a headless first start (`-p`, Agent SDK): they may not load until a later start or an SDK reload
* \[VSCode] Changed the "Remote Control is active" message to stop showing each time a session connects at startup, and the "Browser connected" banner in every session with Claude in Chrome on by default
* \[VSCode] Changed sessions you put in plan mode to reopen in plan mode after a reload, a restart or from session history
* \[VSCode] Changed edits to `.env` and similar files in the new look to show only the text Claude wrote, as in the old look
* \[VSCode] Changed permission prompts that wait for an unfinished Japanese or Chinese word to take keys again once the wait of up to 20 seconds is over
* \[VSCode] Changed the `claudeCode.newLook` setting to a checkbox
* \[VSCode] Changed the mode menu: "Edit automatically" is now "Accept edits", as in Desktop and the terminal; the new look lists only modes, with Effort and Ultracode in the model and `/` menus
* \[VSCode] Changed the prompt cache clock in the new look to show only once the cache has likely expired or after a compaction, without a countdown
* \[VSCode] Changed sign-out: with no Claude view open, a failed sign-out now shows an error and you may stay signed in; behind a process wrapper, the notice says where the sign-out ran
* \[VSCode] Changed the Windows shortcuts to Alt+Y (focus Claude) and Shift+Alt+Y (new tab), since Windows takes Ctrl+Esc and Ctrl+Shift+Esc
* \[VSCode] Changed the working indicator and the in-progress to-do mark from a star to three dots

**7 improvements**

* Improved `/claude-api prompt-audit`: it now flags broad ask-first rules, always-delegate instructions and "treat earlier answers as done" lines, and keeps stop-early guidance the model needs
* Improved the "Autocompact is thrashing" error to name instruction files such as CLAUDE.md when they take up more of the context than anything else
* Improved `/usage` for screen readers: each limit's percentage is now read once, not twice
* Improved sessions whose host app is disconnected: Claude is told that the app's tools can't run, so it moves on instead of retrying each one
* Windows: Improved what Claude is told about Git Bash paths and failed commands, and working-folder tracking (on Pro and Max plans)
* \[VSCode] Improved the session list: you can drop a session anywhere on a group, not only on its header, and View details opens Account & usage there instead of in a chat
* \[VSCode] Improved the new look: the sessions view puts sessions first with usage limits at the bottom, and the `/` menu, right-click menu, session history and Account and usage are easier to read

**76 bug fixes**

* Fixed the model button in the Claude mobile apps keeping the old model after `/model` in a cloud session
* Fixed self-hosted runners reporting a session as failed after the service had archived it or taken it from them; post-session hooks now usually get `completed` or `interrupted` there
* Fixed `/schedule` not listing your organization's self-hosted environments, and creating a cloud environment where one of those could be used
* Fixed charts misreading some cells: `(7` drawn as a negative number, `$1.2bn` without its multiple, `1e-400` and malformed durations as zero, and a first row lost from a table with no header
* Fixed the result of a running command missing from the session transcript when `claude -p` is stopped with SIGTERM
* Fixed TaskUpdate reporting a dependency as added when the other task does not exist
* Fixed starting several worktree-isolated agents at once sometimes failing with "failed to read commondir"
* Fixed `forceLoginOrgUUID` in managed settings refusing its own organization when the ID is written in capital letters
* Fixed the Artifact tool blaming the owner's organization when Claude can't reach the stored data of an artifact shared from another organization
* Fixed the Artifact tool dropping your edits to most pages' built-in styles or body tag on the next publish, after it restored the page's missing source file
* Fixed code display: syntax highlighting breaking a line before `${` in some CSS template literals, and inline code losing its formatting or turning into a link after a `~` right before a backtick
* Fixed "nice(5) failed: operation not permitted" printed for each background job of a zsh command in the macOS sandbox
* Fixed a reply stopped at a permission prompt running again after a cloud, self-hosted runner or Remote Control session restarted
* Fixed `claude stop` and `claude rm` sometimes exiting with no output and no effect right after the background service died
* Fixed Claude in Chrome not connecting on Windows when the path to Claude Code contains non-ASCII characters
* Fixed the report URL from `/insights` not opening on Windows or when the path contains spaces
* Fixed the `/setup-vertex` wizard on Windows not finding a service account key given as `~\keys\key.json`
* Fixed `/terminal-setup` refusing to update a VS Code `settings.json` that has trailing commas
* Fixed `/import` destroying an existing `CLAUDE.md` that isn't saved as UTF-8
* Fixed dropping an image whose file name has an apostrophe pasting its path instead of attaching it, in terminals that quote dropped paths
* Fixed `/keybindings` and `/plan open` reporting a file as opened, and Ctrl+G doing nothing, when no editor is installed
* Fixed `~/.claude.json` being replaced with default settings at startup when the drive returned an I/O error or timed out
* Fixed `/model` listing no gateway models when the gateway returned `"display_name": null` for one of them
* Fixed `claude --resume <name>` and `/resume <name>` not finding a session whose name has zero-width characters, as in Persian and Hindi words and some emoji
* Fixed MCP forms that couldn't be accepted after an optional text field was filled in and emptied again
* Fixed `/config` not saying so when "Show tips" or "Reduce motion" could not be saved
* Fixed `claude plugin list` and VS Code's Manage plugins showing the wrong on or off state for a plugin that managed settings decide
* Fixed messages in IDE extensions and the Desktop app waiting up to a minute behind a plugin's unanswered question or a pane waiting for an answer
* Fixed a retried or edited message coming back into a cloud session's context after a failed request and a restart
* Fixed `/diff` leaving out blank lines and showing wrong line numbers when git's `diff.suppressBlankEmpty` is on
* Fixed terminal color codes in the git status Claude sees at the start of a conversation when git's `color.ui` is set to `always`
* Fixed added and removed line counts in cloud and Remote Control sessions leaving out changed lines that begin with `++` or `--`
* Fixed `/context` listing MCP tools as deferred after the API endpoint had refused tool search
* Fixed `/code-review` with no target printing "REVIEW.md wasn't followed" in repos where only folders untouched by the committed changes have a REVIEW.md
* Fixed `/rewind` leaving out the row of a stopped `context: fork` skill when a message was queued as you pressed Esc, so its edits counted under the prompt before
* Fixed a Haiku, Sonnet or Opus subagent model set in a project's settings not applying in Claude Desktop's Code tab
* Fixed Remote Control showing a session as waiting for input after Stop left an MCP form open, or after an MCP link was accepted
* Fixed `/design-sync` and artifact updates overwriting a teammate's newer edit after a compacted session was resumed
* Fixed `claude plugin marketplace add --claudeai` refusing right after a first sign-in, until two sessions had been started
* Fixed cloud and Remote Control sessions forgetting the focus view when they wake or restart
* Fixed resumed sessions, also in VS Code, showing "Background shell command didn't finish" for a Monitor that had expired or ended by itself
* Fixed MCP servers with five-minute OAuth access tokens getting a token refresh before every request; short-lived tokens are now used for half their lifetime
* Fixed sandboxed `git` on macOS failing on every HTTPS host when a certificate in `NODE_EXTRA_CA_CERTS` has blank lines in it
* Fixed Remove at the worktree exit question deleting files or commits made while it was open, when it had shown none
* Fixed computer use on macOS refusing "Try again" after you grant Accessibility, until Claude Code restarted
* Fixed pull requests opened or merged with `gh api` not being recognized as such in the transcript
* Fixed `/background` leaving its own command in the conversation that the background session continues
* Fixed a background agent losing its task when it was woken in a session that saves no transcript
* Mods: Fixed a toast pushing a warning off the notification line outside fullscreen, a `placement: "full"` pane docking after a long wait, and ctrl+x ctrl+a saying "plugin panel hidden" with no panel
* Fixed `/design-sync` stopping with "no design system" on a large design system that someone outside your organization can edit
* Fixed the one-time auto-compact prompt opening over a history search or menu
* Fixed computer use on macOS leaving your terminal behind the app Claude was using after a turn, if your terminal was in front when Claude started
* Fixed `/exit` in an idle terminal hiding turns made in another terminal when the session was resumed
* Fixed `/exit` in a new session leaving an empty conversation for `--continue` to open
* Windows: Fixed long Bash commands reaching Git Bash cut short: they now arrive whole, or are refused with a message (on Pro and Max plans)
* \[VSCode] Fixed `~/.claude/settings.json` being left empty on macOS and Windows when a save was interrupted in a folder that refuses renames
* \[VSCode] Fixed plugin installs and updates saying the source couldn't be reached for a name with "network" or a package npm says doesn't exist, and showing a general error when git lost its connection
* \[VSCode] Fixed rejecting a single proposed change leaving a broken character when the change swaps one emoji for another
* \[VSCode] Fixed the chat showing only "Loading…" for about 7 seconds on Windows after moving the panel or running Reload Webviews while Claude was working
* \[VSCode] Fixed plugins that redraw often: clicks on their buttons being ignored, and long conversations getting slower by the minute
* \[VSCode] Fixed clicks on a permission prompt's Yes being ignored in some cases in the new look
* \[VSCode] Fixed typing being lost after closing an agent's transcript or a background command's output in the new look, and the plan card's hint saying "Esc to cancel" when Escape sends your comments
* \[VSCode] Fixed the panel crashing on a reply with very deeply nested quotes or lists
* \[VSCode] Fixed the chat sometimes no longer following new output after a command finished
* \[VSCode] Fixed the Cloud tab: sessions with several repositories missing when the open folder isn't their first repository, and archived sessions looking live; they now appear under Archived sessions
* \[VSCode] Fixed the context usage indicator showing full after a session went back from the 400K auto-compact window to 1M
* \[VSCode] Fixed a new session starting in an earlier permission mode after the mode was picked in another tab or window, or while Claude was not running
* \[VSCode] Fixed voice dictation dropping the last words spoken just before you stopped it or pressed Send
* \[VSCode] Fixed most background tasks, such as dev servers, running on in Windows after their chat was closed or the window reloaded between turns
* \[VSCode] Fixed browser tabs being listed above files when typing `@t` or `@te` in the message box
* \[VSCode] Fixed the warning about a broken settings file being replaced by usage and error banners, and added an Open file link to it
* \[VSCode] Fixed `/memory` not leading to CLAUDE.md files: the Memory dialog now has an Instructions row, and Context usage no longer points to the removed `/agents`
* \[VSCode] Fixed a garbled first Korean, Japanese or Chinese word after picking a model or mode in the new look, in each new tab or after a reload; click the message box to type there
* \[VSCode] Fixed the Effort label breaking inside words in a narrow panel in the new look
* \[VSCode] Fixed Manage plugins showing a running MCP server as not loaded when a plugin's own name differs from the name its marketplace lists
* \[VSCode] Fixed the Account & usage dialog vanishing when a permission request arrived

**2.1.334**

December 1, 2026

**Added**

* Added a search box to `/model` when the list has more than 25 models, matching names and model IDs; press ↓ for `s` and number keys (anthropics/claude-code#99239) (anthropics/claude-code#107237)
* Windows: Added `/desktop` and `claude --desktop` on Arm computers
* Added an Auto-compact window row to `/config` to see and change the size that `/autocompact` sets
* Self-hosted runner: Added `--health-host 127.0.0.1` to the orchestrator, for its health and metrics pages
* Added `placement: "full"` and `Client` `autoFocus` so a mod's pane can fill the terminal in fullscreen mode until you press Esc, with its `Client` taking keys from the start
* Added `cacheWrite5m`, `cacheWrite1h` and, for Haiku 5.5, `longPrompt` to `modelPricing`, and `cache_write_5m`, `cache_write_1h`, `long_prompt` to gateway `pricing.overrides`; old keys still work
* Added folder-level REVIEW.md support to `/code-review`: local reviews also follow REVIEW.md files in folders above a committed change
* Gateway: Added `claude gateway --config <file> --check config` to check a config file without starting, and a start now reports a bad managed policy before it connects to Postgres
* \[VSCode] Added an "Open diff" link to edit and write permission cards in chats opened from the session list, except in the new look
* \[VSCode] Added Remove, Edit and Send now for queued messages in the new look
* \[VSCode] Added a Try again button under replies that failed on a server error, overload or lost connection, in the new look
* \[VSCode] Added Quote and Side question for text selected in a reply, as buttons, in the right-click menu and in the Command Palette, in the new look
* \[VSCode] Added a button in the new look that jumps back to the bottom of the conversation after scrolling up
* \[VSCode] Added a count of changed lines in the chat header and a "Review Session Changes" command that open the files Claude edited in a session in one diff tab
* \[VSCode] Added Mermaid diagrams in Claude's replies in the new look, with Show source to read their text and a button that opens them in an editor tab
* \[VSCode] Added a box at the start of each scheduled task round in the new look, with its time and prompt
* \[VSCode] Added "Turn off new look…" to the command menu of the new look
* \[VSCode] Added Ctrl+Shift+Enter (Cmd+Shift+Enter on macOS) for the "allow more" answer of a permission prompt where it asked for a click, and made its ignored-key notices reach VoiceOver sooner
* \[VSCode] Added a row in the new look that shows when Claude is still writing a file, an edit or a command
* \[VSCode] Added a dot on the Session history button and a "Needs input" label in the history, in the new look, for a session you switched away from that is waiting for you
* \[Claude Code on the web] Added a Git providers setting, off by default, that lets Team and Enterprise Owners limit which GitHub organizations and personal accounts can be linked to their organization
* \[Claude Code on the web] Added One-time and Custom to the frequency menu in the New scheduled task dialog, so a cloud Claude Code task can run once or on a cron schedule
* \[Claude Code on the web] Added a confirmation before Rewind in a cloud session, where there's no Undo, with a "Don't show again" option
* \[Claude Code on the web] Added the environment and machine names and IDs to `/status` in your sessions on self-hosted environments, with a copy button for each ID
* \[Claude Code on the web] Added a confirmation before regenerating or deleting a scheduled task's API token
* \[Claude Code on the web] Added a warning in a self-hosted environment's admin details when some runners are too old for a model; it names the model and the minimum Claude Code version
* \[Claude Tag] Added a read-only list of GitHub repositories to a Slack channel's Configure page for people who can't edit the list there
* \[Claude Tag] Added a Connected apps section at the top of Claude Tag admin settings that shows your Slack connection, with a button to manage it
* \[Claude Tag] Added "Copy settings to…" to the menu on Slack workspace and channel pages in Claude Tag admin settings, to share access bundles attached there with other workspaces and channels

**Changed**

* Changed auto-compact's per-model auto setting to near 400K on most current 1M models, `-p` and SDK runs too (rolling out; on now with third-party providers or telemetry off); see `/autocompact`
* Changed Grep to apply fewer ignore files in some sessions, so it can show files that they used to hide
* Changed managed `PostToolUse` hooks so that when a tool can't use a rewrite, Claude gets an error that says so; return the tool's own output shape to keep the rewrite
* Changed `--system-prompt` with a `__SYSTEM_PROMPT_DYNAMIC_BOUNDARY__` line on Bedrock, Agent Platform, Foundry, gateways or with experimental betas off: the text above it gets its own cache breakpoint
* Changed the survey's question on sharing the session transcript: Yes is now y then Tab
* Changed `/design-sync` to say why when a session can't publish your design system to Claude, and to publish with telemetry off too
* \[VSCode] Changed the limit on grouped sessions from 1,000 to 10,000 per project, and added a notice when adding to a group would exceed it
* \[VSCode] Changed diffs to open beside the conversation when Claude is alone in a local window of its own that is 800 px or wider, so that they no longer hide the request
* \[VSCode] Changed usage reset times to follow VS Code's display language when the time format setting is left at its default
* \[VSCode] Changed the MCP servers dialog to offer Reconnect before Authenticate for a server that failed to connect
* \[VSCode] Changed the panel to say "session" instead of "conversation" or "chat" in menus, dialogs and notices, and the "New Conversation" command to "New Session"
* \[VSCode] Changed the open file's path to go with your next message right after VS Code starts or reloads, not only after a click in it; `claudeCode.attachOpenFile` turns it off
* \[Claude Code on the web] Changed unlinking a GitHub account to no longer turn off members' own scheduled tasks on its repositories; those run under Claude's agent identity are still turned off
* \[Claude Code on the web] Changed renaming a cloud run of a scheduled task to rename only that run; before, it could rename the scheduled task too
* \[Claude Code on the web] Changed cloud scheduled tasks you set up manually on claude.ai/code without a repository: most new ones are now Claude Code tasks that open there, not Chat tasks
* \[Claude Code on the web] Changed new cloud sessions on a repository to start without waiting for a descriptive branch name; if none is ready, the branch gets a random-word name
* \[Remote Control] Changed archiving a working, connected session from its menu to ask first; the question says the session may keep running on your computer
* \[Claude Tag] Changed Personal connectors in Claude Tag admin settings from a row with an Edit dialog to a tab of their own under Claude's access
* \[Claude Tag] Removed the earlier Claude in Slack app's remaining answers in workspaces not connected to Claude Tag, Pro and Max accounts included; most people now get a notice instead

**34 improvements**

* Improved Claude apps gateway logs: fewer warnings when Postgres or an upstream is down, none when a client disconnects before the reply starts, and the model in some refused requests' audit rows
* Improved the account email check: it now also refuses your git email as a client's identity, and runs with an API key, Bedrock or Google Cloud's Agent Platform; disable the Privacy plugin to stop it
* Improved the Claude apps gateway to warn at startup when a managed MCP server holds a `${...}` placeholder that Claude Code would send as written
* Improved adding a GitHub event to a cloud scheduled task: Claude now knows the request's fields and events, so fewer attempts fail
* \[VSCode] Improved how failures show in the new look: failed slash commands, edits, reads and MCP calls, blocked tool calls and crashes now say plainly what went wrong, and steps that never ran say so
* \[VSCode] Improved the working line in the new look: it shows the elapsed time and says when Claude is thinking, Claude Code is starting, a slow Stop hook runs or the server is overloaded or silent
* \[VSCode] Improved agents in the new look: rows name the agent and its task, the agent map shows each working one's latest step and folds earlier ones, and a finished agent's card shows its report
* \[VSCode] Improved permission cards for commands in the new look: many now say why a command can't be checked or needs care
* \[VSCode] Improved the model menu in the new look on Bedrock: application inference profile ARNs show as a model family or a short ID, with the full ARN in the tooltip
* \[VSCode] Improved how fast long conversations finish loading in remote windows (SSH, WSL, containers) on Pro and Max plans with no mods installed
* \[VSCode] Improved the permission card in the new look: the row above it takes less room, so more of Claude's reason shows
* \[VSCode] Improved reading in the new look: the `/` menu shows what each command does, links show where they lead, and code in your messages and in Claude's questions shows as code
* \[VSCode] Improved MCP results in the new look: one or two pictures now show first instead of behind a long text
* \[VSCode] Improved tool rows in the new look: JSON lists of records show as tables, plans show their titles, Claude in Chrome steps take one line, and `git diff` wraps changed lines
* \[VSCode] Improved the speed of opening chats with very long turns, of replies with many code blocks, tables or formulas, and of copying long chats with a dark theme in the new look
* \[VSCode] Improved your messages in the new look: deeply nested @-mentioned files show by name, and prompts from plugins, `/loop` or a scheduled task name their sender
* \[VSCode] Improved command rows in the new look: changed files in `git status`, the failing line of a Python traceback, file names in PowerShell lists and commands after an inline script stay in view
* \[VSCode] Improved command answers in the new look: `/code-review` findings get a row each with a file link, plain confirmations read as notes, and `/skill-doctor` columns stay lined up
* \[VSCode] Improved lists in the new look: older models fold under "More models", claude.ai connectors you never connected fold behind one row, and low, wide panels and questions show more rows
* \[VSCode] Improved the mode menu's descriptions of Manual, Edit automatically and Auto
* \[VSCode] Improved background work in the new look: a Show output link opens live output and Stop, rows name the command, and monitor events show the line caught
* \[Claude Code on the web] Improved scheduled task status: the list can say a cloud task's last run failed, didn't run or needs input, and History can say why a run failed
* \[Claude Code on the web] Improved the Allowed domains box in cloud environment settings: it grows to show more of your list instead of scrolling after a few lines
* \[Claude Code on the web] Improved a self-hosted environment's admin details: any session's row opens to show its ID and any runner, and runner IDs now wrap instead of being cut off
* \[Claude Code on the web] Improved revoking a self-hosted session's or runner's token in admin settings: a message now says that the token was revoked
* \[Claude Code on the web] Improved the Default environment list in admin settings: environments are grouped under Anthropic-hosted and Self-hosted headings
* \[Claude Code on the web] Improved cloud sessions with several repositories: the Changes pane names the repository and can switch it, and diff comments now usually tell Claude which one
* \[Claude Code on the web] Improved the scheduled task dialog: templates on the Scheduled tasks page usually open it filled in, and the repository usually sits below Trigger, not in Advanced settings
* \[Claude Code on the web] Improved scheduled tasks: most cloud runs link back to their task, and a task's page labels a connector that needs connecting or was removed
* \[Claude Code on the web] Improved asking Claude in a cloud session which repositories you can add: the list can now include GitHub Enterprise Server ones once you've connected your account there
* \[Claude Code on the web] Improved opening files in a cloud session that isn't running: file links in the chat and Open file in the Changes pane can now start the session, then open the file
* \[Claude Tag] Improved adding plugins and skills to a Slack channel or workspace in admin settings: Owners and some admins can now search the rest of the organization's library there
* \[Claude Tag] Improved Claude's "Your Claude connection expired" message in Slack: pressing Reconnect Claude account after its link expired can now also get you a private reply with a new link
* \[Code Review] Improved the Repositories table in Code Review settings: it shows the review level for repositories reviewed through their GitHub organization, and opens to repositories you add

**201 bug fixes**

* Fixed requests failing with thinking turned off on models that don't accept turning it off: Claude Code now resends without that setting, so the model may think on those requests
* Fixed sessions with an mTLS client certificate switching to expired or unusable certificate files on disk after a single temporary HTTP 400 certificate error
* Fixed worktrees starting from the wrong branch or local HEAD after Claude moved into another repository, and with `--worktree` in some bare repositories whose default branch isn't `main`
* Fixed resuming an unchanged worktree dropping an unpushed commit that only its branch still had
* Fixed a plugin's SessionStart hook being skipped in terminal and background sessions when the plugin finished loading after the session started; a mod on that event can now hear it twice
* Fixed plugins enabled through `--settings` or user settings not loading on the second start of a new machine, including resumed and background sessions
* Fixed sessions stuck behind a gateway that rewrites API errors: an unknown 400 or 422 is silently resent, then without earlier thinking; `CLAUDE_CODE_DISABLE_REPLAYED_THINKING_PROBE=1` turns it off
* Fixed needless auto-compaction, or a false "Prompt is too long" error, after a response hit the output token limit before it wrote any text
* Fixed a session failing on every request after Claude called a tool with an input that is not an object
* Fixed most cases of Claude Code exiting when a session holds a message it can't display: that message now shows a placeholder
* Fixed `/context` drawing the compact buffer as used space when auto-compact is off
* Fixed `/ide` and auto-connect not finding the editor on Linux hosts with no `ps` installed
* Fixed the computer use permissions panel: it now updates as you grant each permission, names your terminal, and opens one window for Accessibility
* Fixed Claude asking which design system to use for every deck or design after you turned your organization's default design system off for yourself
* macOS: Fixed `git` failing certificate checks in sandboxed commands when a corporate CA is trusted through the keychain or `NODE_EXTRA_CA_CERTS`
* Fixed /compact and auto-compact sometimes keeping the model's draft notes in front of the conversation summary
* Self-hosted runner: Fixed a runner or orchestrator hanging forever on a call that never finishes, and a stopped runner staying alive: each call now ends after 60 seconds by default
* Fixed `prompt.attachment` hooks not being asked again on resume after their plugin was updated
* Fixed a failing telemetry collector or signal on the Claude apps gateway dropping exports to other collectors and signals and repeatedly delaying model requests
* Fixed `claude plugin update` not saying that a plugin's npm or bun packages could not be installed when the plugin is a folder of its marketplace's repository
* Fixed OTLP/HTTP exports in Claude Desktop sessions still sending an expired sign-in token after the token was renewed
* Fixed `/design-sync` showing no component previews for Storybooks that use CSF factories (`preview.meta`, `meta.story`)
* Remote Control: Fixed it turning back on by itself after you switched it off in `/config` while it showed a sign-in failure
* Fixed the PowerShell permission prompt showing thousands of characters of encoded text when PowerShell couldn't be started
* Fixed `/design-sync` refusing to run in a signed-in session after a Claude Code process of this version or later ran on the same machine with an API key
* Fixed Remote Control and self-hosted runner sessions exiting when a message from their host arrived in two parts
* Fixed @-mentions picked from the menu finding no agent when the agent's name contains "agent-"
* Fixed `/cd` not loading the new folder's CLAUDE.md after entering and leaving a worktree
* Fixed `claude -p --resume` failing with no message for a session title that contains a colon
* Fixed `claude purge` reporting success when the history file is a symlink: it now reports that item as not deleted and says where to remove the prompts
* Fixed `/export` never finishing after a subagent ran when a mod draws assistant messages
* Fixed Stop being ignored for up to a minute in cloud sessions waiting for refreshed credentials
* Fixed a running workflow's progress not being saved after the session moved to another folder or worktree
* Fixed `--continue` not restoring the permission mode and worktree of a session that held only slash commands
* Fixed a branch made with `/branch` under `--agent` losing the agent when resumed
* Fixed `/model` not naming the effort level in screen reader mode
* Fixed saving a plugin's options turning an untouched list option into one string
* Fixed plugin install records: a failed read of the list during an install no longer drops other plugins' records, and project or local installs are recorded for the launch folder after a shell `cd`
* Fixed hold-to-talk voice dictation losing the last words when Space was pressed or held again while "Transcribing…" was showing
* Fixed `/design-sync` stopping with "still connecting" when run as the first prompt (`claude /design-sync`): it now waits up to 10 seconds for the connection
* Fixed `/design-sync` refusing to publish large design systems to Claude: it now takes up to 4,080 files, up from 1,024
* Fixed `.worktreeinclude` skipping files whose names are not ASCII
* Fixed Code Mode drawing tool calls as empty rows, hiding a script's error, and calling a finished script lost after a resume, when a mod adds to or rewrites tool results
* Fixed Code Mode counting a script's tool calls toward the context size, which caused early compaction, and sending an image or PDF again after the API rejected it
* Fixed Code Mode freezing the terminal while checking a script's `rm` of many files, refusing a hook-allowed MCP skill, and showing an MCP call as called after you pressed Esc at its permission prompt
* Fixed subagents in Code Mode failing again in 2.1.333 with "Agent stalled" and losing their command when a script ran for more than 10 minutes
* Fixed some cases of Code Mode scripts overwriting an outside edit of a file after `/compact`
* Fixed settings changes going unnoticed when the file was replaced just as Claude Code began watching it
* Fixed MCP servers causing high CPU use when they ask for a zero retry delay and keep closing their event stream, and memory growing each time a connection drops and reconnects
* Windows: Fixed official plugin marketplace updates failing when another program briefly held one of its files
* Fixed one-line JSON tool output not expanding on click in fullscreen mode
* Fixed several Skill calls in one reply each re-sending the agent list and MCP server instructions
* Fixed Vim mode's `p`, `x`, `s`, `r`, `~`, text objects and Visual-mode edits breaking an image or pasted-text placeholder, which dropped its content from the prompt
* Fixed Vim mode keys acting unlike Vim: `b` skipping empty lines, `db` joining lines, `dF` taking an extra character, `ci"` at escaped quotes, `;` after `t`, and arrow keys after `r` or `f`
* Fixed Markdown table borders out of line when a cell holds a tab, an ideographic space or a no-break space, and MCP tool results out of line when their keys have wide characters
* Fixed the cursor landing one character off on wrapped prompt lines that start with a full-width space
* Fixed MCP forms blocking Accept after a valid pick, a pasted date such as “tomorrow” staying marked invalid, and a typed date being replaced by an older answer
* Fixed the reason being left out when an Agent SDK `PreCompact` callback hook blocks a compaction
* Fixed the git commands printed by `claude plugin tag` failing when the repository path has a space
* Fixed `claude plugin details` not listing agents that `plugin.json` names by file (anthropics/claude-code#99999)
* Fixed `/memory` naming `~/.claude/CLAUDE.md` when `CLAUDE_CONFIG_DIR` points elsewhere (anthropics/claude-code#113013)
* Fixed missing checkboxes on task list items that start with a heading, quote, list or code block
* Fixed the Grep tool's description naming an `include` parameter that doesn't exist (anthropics/claude-code#112938)
* Fixed the LSP tool showing results from git-ignored files with non-ASCII names, and wrong paths on Windows for servers that encode the drive colon as `%3A`; ignored files are now left out there too
* Fixed `/stats` leaving out today where daylight saving time skips midnight, and showing no models after switching date range while scrolled
* Fixed files that start with a UTF-8 byte-order mark being misread: `.mcp.json` in `/team-onboarding`, custom themes, a plugin's `.lsp.json` and `claude gateway`'s managed settings
* Fixed colors being lost in command output (some 256-color and true colors, or any sent with underline) and, for colors written with colons, on the later lines of a multi-line status line
* Fixed `/plugin list` marking a working plugin as "couldn't load" when a namesake from another marketplace failed, and a disabled favorite being listed twice in the Installed tab
* Fixed `/hooks` showing no hooks for an event whose plugin hooks have a matcher it does not take
* Fixed a stray icon and misaligned row in the `/` menu for commands named `agent-*`, `file-*`, `mcp-resource-*` or `mcp-template*` (anthropics/claude-code#73911)
* Fixed `/remote-env` reporting success when the setting couldn't be saved
* Fixed path suggestions, in the prompt and the `/add-dir` dialog, showing results for older text over what you typed since
* Fixed stream-json input: a user message whose `uuid` is null is handled as one without a uuid
* Fixed scheduled tasks with a cron step over 59 minutes or 23 hours being listed with an interval they do not run at
* Fixed sign-in waiting forever when its sign-in page could not be shown
* Fixed voice dictation falling back to English when the language is Norwegian Bokmål or Nynorsk
* Fixed full-width digits not choosing an option in questions with previews
* Fixed importing MCP servers from Claude Desktop giving two servers the same name
* Fixed WebFetch not converting pages whose content type is written in capitals, and reporting "Command failed with no output" when it could not connect to a host with several addresses
* Fixed `claude auth status` reversing Hebrew and Arabic folder names, which left the VS Code session history empty (anthropics/claude-code#99816)
* Fixed `claude -p --continue` exiting with no message when the previous conversation could not be loaded
* Fixed Bash reporting a failure when a grep, rg, diff or git diff with a variable set before it, such as `LC_ALL=C grep`, finds no match, except after `&&`
* Fixed `CwdChanged` and `FileChanged` hooks: `watchPaths` from HTTP hooks being ignored, and a slower hook from an earlier `cd` replacing the paths of a later one
* Fixed agent team messages showing "\[invalid id]" as the pane ID under cmux (anthropics/claude-code#112605)
* Fixed `/insights` failing when a saved session contains a tool call with no name (anthropics/claude-code#101933)
* Fixed Read numbering a file's lines from 0 when it is called with offset 0
* Fixed the Agent SDK blaming a libc mismatch when `cwd` does not exist (anthropics/claude-code#97275)
* Fixed Glob and Grep finding nothing for a pattern that starts with `./`, and Grep for a list with a brace pattern, such as `*.{ts,tsx},*.js`
* Fixed wrong line numbers after the first change in the snippet Claude is given when a file it read changes on disk
* Fixed a user's shell alias named `hash` or `typeset` running in every Bash command (anthropics/claude-code#101498)
* Fixed a plugin from a claude.ai-hosted marketplace refusing to update or download again in another project where it was enabled
* Fixed the Bedrock setup's profile picker listing `[services …]` and other sections of `~/.aws/config` that are not profiles
* Fixed nested braces in a rule's or skill's `paths` (such as `src/{a,b/{c,d}}/*.ts`) expanding wrongly, so some of the files they name never matched
* Fixed NotebookEdit reporting a markdown cell as a code cell to hooks and SDK hosts
* Fixed Read sending a notebook's output image with the wrong format when its bytes don't match its saved type
* Fixed `${user_config.KEY}` in plugin skills and agents not using the option's declared default
* Fixed an agents view row going back to "needs input" when a suggested reply was saved while its question was being answered
* Fixed Claude Code hanging after the worktree exit question when a later step failed
* Fixed the LSP tool giving the line of an annotation or comment instead of the symbol's name
* Fixed /resume renaming or previewing the wrong session after collapsing and reopening its group
* Fixed `--tmux` and `--worktree` after `--`, or as another flag's value, being read as flags (anthropics/claude-code#111498)
* Fixed a background session's status being undone by a `/clear` or `/cd` saved at the same moment
* Fixed teammates and TaskCompleted hooks getting a task's old subject or description when the same update changes it
* Fixed pasted text being swallowed when a key chord such as Ctrl+X was waiting for its second key
* Fixed a false "matches no known tool" warning for `Cd(...)` deny rules (anthropics/claude-code#104546)
* Fixed IDE diagnostics being lost for a whole turn when the IDE's reply contained a malformed entry
* Fixed an agent team teammate no longer showing that it waits for its lead's approval when an earlier tool call of the same turn was answered first
* Fixed LSP tool calls wrongly reporting no server for a file during a plugin reload, and plugin language servers that list an upper-case extension such as `.R` getting documents as plain text
* Fixed Edit writing curly quotes into code when the text it replaced was given with a `\u2019`-style escape
* Fixed a freeze when opening the transcript after tool output with very deeply nested JSON
* Fixed skills not reloading when their folder is located under a `.git` directory
* Fixed /teleport, /autofix-pr and cloud agents asking you to log in right after your login was refreshed
* Fixed a cloud session's worker skipping SessionEnd hooks when its session was archived
* Fixed files attached to the message Claude was working on, other than images, going missing when a cloud session moved to a new container mid-turn
* Fixed sessions with more than 4,096 skills resending the skill list and losing prompt cache on every resume
* Fixed some plugin installs using far more disk space than the plugin needs: past a limit, the plugin is now refused with an error
* Fixed macOS's dialog for installing the developer tools opening when a mod runs git on a Mac that doesn't have them
* \[VSCode] Fixed the sign-in screen briefly appearing over a working sign-in after a settings change
* \[VSCode] Fixed display in the new look: plugin bars and pictures cut off in short panels and wide tabs, the chat jumping under plugin rows, and long chats looking empty while they open
* \[VSCode] Fixed the diff tab for a proposed edit opening over a chat in an editor tab
* \[VSCode] Fixed a session's automatic title replacing the name being typed while renaming it in the session list
* \[VSCode] Fixed an agent's transcript showing text meant for Claude around its subagent's report in auto mode
* \[VSCode] Fixed plugin drawings: links lost keyboard focus and clicks at each redraw, and drawings did not show on `/compact` output or a canceled compaction in the new look
* \[VSCode] Fixed messages looking sent while they waited behind a plugin's question in the new look; they now show as queued and can be edited or removed
* \[VSCode] Fixed the extension's background helper process counting as a session in the `claude_code.session.count` metric and admins' usage analytics
* \[VSCode] Fixed "Open Claude in Terminal" missing screen reader mode when showing the updated terms, and screen readers stopping on the separator dots of banners in the new look
* \[VSCode] Fixed "Edit prompt and retry" on a paused response replacing the text in the message box
* \[VSCode] Fixed Accept and Reject Proposed Changes doing nothing from the command palette with more than one window
* \[VSCode] Fixed raw `<pasted_content>` tags showing in prompts after forking or rewinding a session
* \[VSCode] Fixed the mode button in the new look saying "Manual" during a slow start when the session then ran in another mode
* \[VSCode] Fixed charts staying hidden for a minute when a long session opens on a slow computer, and Shift+click or drag selection failing after Select All just after a chart was drawn
* \[VSCode] Fixed Yes on a permission request ignoring clicks until the mouse moved in the new look
* \[VSCode] Fixed Cmd/Ctrl+Esc doing nothing on the Welcome page, in an empty window, or while signed out
* \[VSCode] Fixed typing being interrupted when a request for more usage is answered late
* \[VSCode] Fixed Windows paths in replies and plans losing the backslash before folders such as `.claude` or `__tests__` in the new look
* \[VSCode] Fixed the session list closing after a window reload
* \[VSCode] Fixed the extension not starting when a floating editor window was slow to reopen
* \[VSCode] Fixed diffs in the new look: blank at first and closed by a second click, removed lines faint in some themes, string colors below a docstring, and code wrapping inside `->` or `--force`
* \[VSCode] Fixed `chat.editor.fontSize` values of 12 and 14 in the user settings.json being ignored in the new look
* \[VSCode] Fixed the limit-reached banner in the panel calling the weekly limit "weekly Sonnet limit" on Pro and Enterprise plans
* \[VSCode] Fixed Yes on a file edit in the new look dropping changes made in a read-only diff tab by Replace All or by another extension
* \[VSCode] Fixed failed tests, builds, type checks and linters piped through commands such as `head` or `tail` showing as passed in the new look
* \[VSCode] Fixed chats losing your shell's `OTEL_EXPORTER_OTLP_ENDPOINT` when a window reopens on a Claude Code chat with GitHub Copilot Chat on and its OpenTelemetry export off
* \[VSCode] Fixed unanswered Consumer Terms showing as a crash: the panel now says what to do and how to answer them
* \[VSCode] Fixed the Learn Claude Code checklist asking people in Auto mode to switch to Edit automatically, and renamed that step
* \[VSCode] Fixed the usage limit banner in the new look still saying the limit was hit after it had reset, and added a note to its warning when usage credits are on
* \[Claude Code on the web] Fixed the Files pane saying "No matching files" when a running cloud session didn't answer the search in time; it now says the search failed and offers Try again
* \[Claude Code on the web] Fixed a new cloud session sometimes starting without environment variables or a setup script you saved after you began typing your first message
* \[Claude Code on the web] Fixed typing a new date for a one-time scheduled task clearing the whole date as soon as you started on the year
* \[Claude Code on the web] Fixed scheduled tasks sometimes skipping a run when a saved GitHub token expired just as the run was due; the token is now renewed and checked again
* \[Claude Code on the web] Fixed API calls that use a network secret failing with a 502 error when the API took over 30 seconds to start responding; it now has up to 5 minutes
* \[Claude Code on the web] Fixed cloud environment variable values that run into an unquoted #, such as COLOR=#fff, being silently cut on save; Save now stops and tells you which line to fix
* \[Claude Code on the web] Fixed the branch list for a new cloud session: Enter now picks what you typed or the only match, and your pick stays across Anthropic-hosted environments on one repository
* \[Claude Code on the web] Fixed the Archived tab of your sessions sometimes listing only the cloud session you had just archived, with your older archived sessions missing
* \[Claude Code on the web] Fixed the browser's Back button opening a not-found page after you delete a scheduled task from its own page
* \[Claude Code on the web] Fixed the browser's Back button dropping unsaved changes in the scheduled task dialog without asking; for Claude Code tasks it now asks first
* \[Claude Code on the web] Fixed most cases of an open cloud or Remote Control session switching back to the model picked there after the model was changed on another device
* \[Claude Code on the web] Fixed images, very large diffs and files only renamed sometimes missing from a cloud session's Changes pane; they are now listed without a diff
* \[Claude Code on the web] Fixed paused self-hosted sessions left open in the browser not resuming when you click or type in the message box, and Rewind to here failing in some of them
* \[Claude Code on the web] Fixed choosing Private for a session showing an error when you had already stopped sharing it, such as in another tab
* \[Claude Code on the web] Fixed scheduled tasks: Save grayed out while typing GitHub filter names, a one-time task's name or instructions not saving after it ran, and some notifications opening Home
* \[Claude Code on the web] Fixed a message to a cloud session being sent without an attached file when its upload failed; the message and file now stay in the box so you can try again
* \[Claude Code on the web] Fixed `gh api --paginate` failing after the first page of a github.com repository's list, such as its issues, in cloud sessions
* \[Claude Code on the web] Fixed the new session page switching to an Anthropic-hosted environment after your organization's default self-hosted one was deleted; it now asks you to choose
* \[Claude Code on the web] Fixed some crashes and failed starts in a self-hosted environment showing as an API or sign-in error; the card now says Claude Code stopped or couldn't start
* \[Claude Code on the web] Fixed the settings button on a cloud environment's row in the environment menu being hidden from screen readers
* \[Claude Code on the web] Fixed a one-time scheduled task's time resetting to 9:00 AM when you edit it to repeat daily or weekly; the form now starts from the task's saved time
* \[Claude Code on the web] Fixed an open cloud session sometimes looking idle with no Stop button after a message from another device, or being marked read while you were away
* \[Claude Code on the web] Fixed Add repository in a cloud session saying no repositories were found when GitHub isn't connected; it now asks you to connect GitHub
* \[Claude Code on the web] Fixed some cloud sessions started from an uploaded local repository resuming outside it after another repository was added; they now resume in the uploaded one
* \[Claude Code on the web] Fixed cloud sessions watching a GitHub pull request often getting a second update with nothing new in it after a reviewer left inline comments without a summary
* \[Claude Code on the web] Fixed connectors failing to connect in some older cloud sessions when you reopen them
* \[Claude Code on the web] Fixed a false HTTP 403 error sometimes appearing in cloud sessions when git rejected a push because the remote branch had newer commits
* \[Claude Code on the web] Fixed the Enable notifications prompt opening while you type in a session, which could lose some of your words; it now waits until you pause with the message box empty
* \[Claude Code on the web] Fixed a scheduled task losing the GitHub trigger you had just added when saved with a blank filter condition; Save now stops at the blank condition
* \[Claude Code on the web] Fixed some cloud sessions not offering Create PR for commits pushed after their pull request merged
* \[Claude Code on the web] Fixed some background tasks in a self-hosted session still counting as running after the session lost its runner; most now show "Not connected"
* \[Claude Code on the web] Fixed some new cloud sessions failing to start because the branch you last picked had since been deleted on GitHub; they now start from the repository's default branch
* \[Claude Code on the web] Fixed clicking the X or Edit on a waiting message in a cloud session being refused when the message box already had a draft; the message's text now usually joins the draft
* \[Claude Code on the web] Fixed Free accounts being sent to the plans page on the web when opening a session someone shared by link; they can now usually read it
* \[Claude Code on the web] Fixed archiving a cloud session sometimes stopping its background tasks without asking; Archive now usually asks first when one is still running
* \[Remote Control] Fixed Send now on a waiting message ending background subagents in sessions started with `claude remote-control` (v2.1.321 or later); they now keep running
* \[Remote Control] Fixed the Stop button coming back in some sessions, with nothing running, after you press Stop at claude.ai/code while Claude is replying
* \[Remote Control] Fixed some files in a session's Changes pane failing to open, or opening the wrong file, when Claude Code was started in a subfolder; requires Claude Code v2.1.292 or later
* \[Remote Control] Fixed some sessions on a default branch other than main being compared with main, which could list changes the session never made and offer Create PR
* \[Claude Tag] Fixed a channel's or workspace's Environment setting naming your organization's default when the workspace or Slack page sets another; it now says where it's inherited from
* \[Claude Tag] Fixed the Configure page not offering channel managers a way to create the channel's own access bundle when another bundle was already attached to the channel
* \[Claude Tag] Fixed `MCP_TOOL_TIMEOUT` set in a cloud environment's variables being ignored in nearly all sessions Anthropic hosts
* \[Claude Tag] Fixed a custom connector's page in Claude Tag admin settings showing "This connector isn't connected any more" after you changed its hosts; it now opens at its new host
* \[Claude Tag] Fixed bundle summaries in Add a channel rule and Auto-join channels leaving out connectors and domains; they now count a bundle's connectors, repositories and allowed domains
* \[Claude Tag] Fixed typing a date in the Hour field on the Network events tab of Claude Tag's Activity page; each keystroke was rewritten and could leave the wrong date
* \[Claude Tag] Fixed limit boxes on Claude Tag's spend limits page dropping a typed comma, so 62,50 became 6250; 62,50 now shows an error and can't be saved
* \[Claude Tag] Fixed headings in a Slack message from Claude sometimes turning into plain text when Claude edited that message later
* \[Claude Tag] Fixed Stop in a Slack channel thread sometimes stopping Claude's other work in the channel when pressed while Claude was still starting
* \[Claude Tag] Fixed lost edits: leaving the spend limits page with an unsaved organization-wide or default limit asks first, and holding Backspace to clear text keeps saved Blocked channel patterns
* \[Claude Tag] Fixed a Slack thread sometimes staying silent when Claude starts a task there from the channel and fails right at the start; Claude now posts a failure notice
* \[Claude Tag] Fixed untagged replies in a channel thread sometimes never reaching Claude while its session was restarting after a self-hosted runner failed; they now reach the next runner
* \[Claude Tag] Fixed Claude's Slack notice that its environment isn't available linking to a page without that setting; it now links Claude Tag settings
* \[Claude Tag] Fixed Slack still showing "Working…" and Stop after a thread's first message was deleted, and the Home tab's model menu listing some models by raw ID
* \[Claude Tag] Fixed OAuth client-credentials and JWT-bearer connections failing when the provider's token response gives the token's lifetime as text instead of a number
* \[Code Review] Fixed Code Review's Add a repository dialog letting you select a repository already on your list when its GitHub name has capital letters; it's now checked and grayed out

**2.1.333**

November 30, 2026

**Added**

* Added REVIEW.md support to `/code-review`: local reviews now follow the root REVIEW.md on your repository's default branch
* Added the ability for Claude to stop one running agent of a workflow while the others continue
* Gateway: Added `error.details.error_code: spend_limit_reached` to the 429 for a user's reached spend limit
* Added `CLAUDE_CODE_DISABLE_POWERSHELL_PARSER_OVERLAP=1` to stop a slow PowerShell parser before its retry starts, so the two don't run together
* Added a notice when a held message from another session expires unanswered
* Self-hosted runner: Added a one-time notice to a subagent resumed by a new Claude Code process, on any runner, that earlier unpushed file changes may be gone
* Added a `Runs` list to `claude plugin validate` for the commands and servers that a plugin's or marketplace's own files name
* Added a Built-in tab to `/plugin` that lists built-in plugins by group with plain names, and shows the ones your organization's settings lock on or off
* Added the ability for any mod to send its own records to your OpenTelemetry collector, as `claude_code.plugin_event`
* Added the names a mod registers to `claude plugin validate --json`, with a mark on calls that may register other names
* Added `consent` to `$.prompt.submit` and `next.origin.isByPerson` for mods: a prompt sent in answer to your press, typed command or answer counts as a turn you started
* Added `wait: false` to `$.prompt.submit` for mods: the prompt enters the running turn at its next step instead of waiting for the turn to end
* Added `CommandRow` so mods can draw a command's slash menu label
* Added `session.end` for mods when Claude Code restarts itself (as on /tui) and, with the new reason `unload`, when the mod's plugin is turned off or uninstalled
* Added `lasts: "transcript"` to `$.state.set`, so a mod's value comes back on resume and fork, follows a rewind and survives compaction
* Added drawing for the rows a mod names: the terminal raises `ui.render` at the row's name and shows one dim line of its text where no mod draws it
* Added `name` and `data` to the rows a mod appends with `$.session.append`, read back with `$.session.messages({ name })`; a named row may have no content
* Added `$.ui.render` so a mod can draw a component that other mods wrap, restyle or replace
* Added `terminal` and `sandbox` options to `$.process` for mods
* Added `$.http.stream` for mods to read a response body as it arrives, `{ base64 }` request bodies on `$.http.fetch`, and `timeoutMs` (up to ten minutes) and `redirect: "manual"` on `$.http.fetch`
* Added `dispose()` to what a mod's `$.command.register`, `$.tool.register` and `$.agent.register` calls return
* Added reading another saved session of the project with `$.session.messages({ id })`, for mods in terminal sessions
* Added `$.session.messages({ id })` for mods to read the running session's rows since its last compaction, each with a handle
* Added an `Ask` render site so a mod can explain a tool's permission prompt by drawing above it, and `tool_use_id` in the `AskUserQuestion` render props
* Added `$.session.load` for mods to resume, clear, branch or rewind the conversation between turns
* Added a `session.load` event for `/resume`, `/clear`, `/branch` and `/rewind` that a mod can veto; hooks on `*` or `session.*` now hear it
* Added a `session.state` event for mods (busy, waiting, idle), with `state` on `$.session.info()`; existing `*` and `session.*` hooks start hearing it
* Added punctuation characters such as "/" or "?" as a mod Button's hotkey
* Added the `ui.key` mod event: in the terminal, a hook that names it can pass on or take a key pressed at the prompt, in a pane or above the prompt, or swap it for an editing or moving action
* Added compare-and-set for files in mods: `$.fs.stat` returns a `version`, and `$.fs.write` and `$.fs.remove` accept `ifVersion`
* Added `$.fs.remove`, `$.fs.rename`, `$.fs.copy` and byte writes on `$.fs.write` for mods
* Added compare-and-set to a mod's `$.store`: read a key with its version, then `set` or `delete` with `ifVersion` to act only while the key stands at that version
* Added traits for tools a mod registers with `$.tool.register`: read-only, concurrency-safe, destructive, runs code, a search hint, a when-to-use line and a display title
* Added `content` and `isEnd` to a mod's `tool.run` answer, to give Claude text and image blocks for a tool call and to end the turn after it
* Added a `Placeholder` render site so a mod can set the empty prompt's dim example line, and an "Example prompts" switch in `/plugin` to turn the "Try …" examples off
* Added `promptCache` to a mod's `$.session.usage()` and `session.measure`: whether the prompt cache is warm, when it expires and why it last missed
* Added `$.model.stream` for mods: a model completion read piece by piece as it is written
* Added `schema` and `thinking` to a mod's `$.model.complete` call, for JSON replies and extended thinking; results now name the model that answered
* Added `$.session.waitUntil` for mods, so `claude -p` and SDK runs wait up to 30 seconds at exit for work a mod registers
* Added `pluginId`, and `isOfficial` where it applies, to `next.origin` on a mod's own `$` calls; mod tests that compare that origin exactly need the new fields
* Added read-only `$.state` values for mods under `plugin: "engine"`: the permission mode and rules, MCP servers and terminal focus
* Added a read-only `$.state` value for mods under `plugin: "engine"`: the loaded plugins
* Added `place`, `key` and `priority` options to `$.ui.toast`, so a mod can keep, replace and remove one line on the notification bar
* Added `wait` to `$.ui.open` for mods: the call resolves when the pane closes, with the `value` passed to `$.ui.close`
* Added streaming methods to the nouns mods provide: write one as `async function*`; a second parameter with no default is handed `{ signal }`
* Added `agentId` and `tool_use_id` to `next.origin` on a mod noun's events, so a hook can tell which subagent or tool call asked
* Added a `Used by` row to `/plugin`, listing the mods that call a noun a mod provides
* \[VSCode] Added the `claudeCode.newLook` setting to try a new look for the panel; it applies after a reload
* \[VSCode] Added a note in the conversation when a fallback model answers
* \[VSCode] Added a note to the diff tab and the permission prompt when Claude writes over a file that the editor can't show
* \[VSCode] Added a notice when an MCP server asks for input that the panel cannot show, which was declined silently
* \[VSCode] Added Deny, Deliver and Always deliver buttons for held messages from other sessions
* \[VSCode] Added a Sign in link to the error shown when the Claude apps gateway no longer accepts your session

**Changed**

* Changed SDK sessions to end background commands, monitors and wakeups once the host is gone and no subagent runs; `CLAUDE_CODE_PRINT_BG_WAIT_CEILING_MS=0` opts out; stream-json adds `keep_alive` lines
* Changed `--allowedTools` and `--tools` to stop the launch on some lists given as several values; put the list in one value, such as `--allowedTools "Read,Edit,Write"`
* Changed compaction so that uploaded files, downloads and saved tool results are no longer re-attached afterwards; Claude can read them again when it needs them
* Changed Code Mode to be available in sessions that have OpenTelemetry tracing on; each tool call that its code makes now gets its own spans
* Changed `/team-onboarding` on Team and Enterprise plans to offer team sharing only in a session on your claude.ai login
* Changed the You should know plugin: a topic from an earlier session can come up again in different words, though exact repeats are still dropped
* Self-hosted runner: Changed a `SessionEnd` hook that passes its time limit on some Linux hosts to also end background programs it started; finish in time, or use the post-session hook
* macOS: Changed Claude's `find` and `grep`, and Grep and Glob in the desktop app's Code tab, to skip `~/Library/Containers` and `~/Library/Group Containers` when searching from above them
* Changed `claude mcp add-from-claude-desktop` on WSL to skip and name servers with values that look like Windows paths or use unset variables, and to say which config file it imports from
* Changed the terminal progress bar, now following the tab's busy status, `/radio`, spinner tips and the tab title's busy mark into built-in plugins you can turn off in `/plugin`
* Changed `/stickers`, `/radio`, shipped spinner tips and words, example prompts and the tab title's mark to need their built-in plugins running; `spinnerTipsOverride` tips and `spinnerVerbs` still show
* Changed the message for a command whose built-in plugin is off or not running to name the plugin as `/plugin` lists it
* Changed what `/compact` prints to reach `session.append` by door `compaction`; this breaks mods that match `/compact`'s output on door `command`
* Changed `prompt.attachment` hooks so a resume reuses a hook's rewrite or leave-out of an attachment without asking again, unless a new mod hooks it or `$.ui.invalidate('prompt.attachment')` is called
* Changed the spinner and turn-end words into a built-in mod you can turn off in `/plugin`
* Changed the built-in verbs mod to also run in `-p`, the SDK, Desktop and IDE extensions; turning it off now applies to conversations exported from VS Code
* Changed command answers to name only the plugin that wrote them
* \[VSCode] Changed the Cloud session list to keep hiding a newly teleported session for as long as its local copy exists
* \[VSCode] Changed `vscode://anthropic.claude-code/open` links to refuse prompts over 5,000 characters
* \[VSCode] Changed the output log to show Claude Code's debug lines after start-up only at log level Debug

**32 improvements**

* Improved how long Bash commands wait for the Bash edit diff in very large git repositories; after 8 failed tries with no quick success it stops trying there for the session
* Improved the error when macOS refuses to start Claude Code's sandbox with `sandbox_apply: Operation not permitted`: it now names the likely cause, another sandbox
* Improved memory use in terminal sessions, in sessions that load a mod, and in `/usage` on machines with many recent sessions
* Improved showing very long diffs in screen reader mode and with syntax highlighting off, which could freeze for seconds and use a lot of memory
* Windows: Improved the wait before a PowerShell command runs on slow machines, and how fast most command hooks start under Git Bash
* Improved input responsiveness during tool calls in long sessions with many hooks configured
* Windows: Improved the speed of image paste
* Improved background session start-up failures: `daemon.log` now shows the start of the error on macOS and Linux, and a macOS folder refusal points to Privacy & Security
* Improved how fast keys, Esc and Ctrl+C respond on slow disks while a Bash command that writes many files is checked for permission, in auto mode too
* Improved the speed of computing file diffs, most of all for large rewrites
* Improved recovery when the API refuses images for their size and lists them: only those images are removed, and they stay removed on later turns
* Windows: Improved adding and updating git plugin marketplaces: they now retry when another program is using the freshly downloaded files
* Improved Artifact tool asset uploads to accept files of up to 32 MiB, up from 20 MiB
* Improved the Amazon Bedrock "model identifier is invalid" error: when Claude Code can't confirm a region prefix such as `eu.`, it now says so and how to fix it
* Improved `claude plugin validate` to list the names a mod spells at its `$.command.register`, `$.tool.register` and `$.agent.register` calls
* Improved `/diff` to say when its ask button doesn't attach a file
* Improved speed with mods loaded: a hook whose matcher doesn't match no longer slows down the calls, rows and requests it doesn't apply to
* Improved typing speed with mods loaded: a `prompt.edit` or `prompt.autocomplete` hook whose matcher doesn't match no longer slows down the keys it doesn't apply to
* Improved how quickly mods load at start-up and in `claude plugin validate`
* Improved type-check speed for mods with many `tool.call` matchers, in `claude plugin validate` and in editors
* Improved `claude plugin validate`: it now lists mods whose `ui.key` hook may take Enter in the prompt box
* Improved `$.session.authorize()` in mods: a handle for a saved claude.ai sign-in now keeps working after the sign-in refreshes
* Improved `ui.offer`: a mod can now also decline the "Your issue has been closed" notice
* \[VSCode] Improved typing speed in the Slash commands filter when many skills and commands are installed
* \[VSCode] Improved the speed of opening and searching Manage plugins when many plugins are available
* \[VSCode] Improved performance of long conversations while a plugin redraws
* \[VSCode] Improved the speed of copying a long conversation that contains math
* \[VSCode] Improved screen reader support across the panel: permission cards, session lists, attachments, plugins, the agent map, dialogs and menus now have names, headings and announcements
* \[VSCode] Improved opening sessions from the Cloud tab: Remote Control sessions are labelled, a refused open says why, and a failed open links to claude.ai
* \[VSCode] Improved the time to open the first chat where a slow shell profile held up a recent chat: the profile now runs at window start, even if you don't open Claude
* \[VSCode] Improved speed and memory use: a session reopened in a git repository answers sooner, typing and selecting stay smooth with several chats open, and closed diffs are freed
* \[VSCode] Improved memory use when restoring very long sessions with many compactions, which could run the extension host out of memory

**163 bug fixes**

* Fixed `claude -p` on macOS and Linux losing the end of a successful run's piped output when the reader lagged; it now waits up to 30 seconds and warns if any is unread
* Fixed the first prompt, subagents and `-p` waiting up to 10 minutes when `git status` is very slow or stalls; Claude now continues after 30 seconds
* Fixed reading a larger file, large MCP results, `@` mentions and `/context` hanging for 10 minutes or more when the token count request got no answer
* Fixed tool calls to HTTP MCP servers that offer no GET stream hanging for up to 5 minutes after the server or a proxy closed the response stream without an answer
* Fixed memory growing by gigabytes and CPU staying at 100% on Linux while a build or other command creates and removes many files in the repository
* Fixed background sessions failing with a model error after `/background` or a wake, when `--model default` or a blocked `--model sonnet` had resolved to a model the account lacks
* Fixed a turn hanging on a plugin's language server that exits or stays silent while starting: an exit now fails the call at once, and a silent server's call gives up after 60 seconds by default
* Fixed `!` commands in cloud and headless sessions hanging for ten minutes when the command reads standard input
* Fixed an `asyncRewake` hook that keeps exiting quickly with code 2 waking Claude in an endless loop; wakes now stop after 8 in a row (`CLAUDE_CODE_STOP_HOOK_BLOCK_CAP` changes it)
* Fixed Claude Code exiting with no message in fullscreen mode, and background sessions showing no reason, when `sandbox.failIfUnavailable` is set and the sandbox can't start
* Fixed a stopped reply sometimes running again when a remote session restarted with a background notice queued after the Stop, and Claude not seeing a message you stopped during a restart
* Fixed pull requests opened with `gh api` being left out of the pull request count and session link when the command was multi-line, quoted its path, or used `--input`
* Fixed subagents reporting the main conversation's effort level to hooks and shell commands after a model fallback
* Fixed a subagent's own MCP server getting the tool descriptions of another MCP server with the same name
* Fixed a renewed or newly added mTLS client certificate not reaching model requests when a server answers with an HTTP 400 certificate page; certificate errors now say what to check
* Fixed `/model` and SDK model switches failing at the first "overloaded" answer from the API: the model check now retries for up to 2.5 seconds
* Fixed `CLAUDE_CODE_RESUME_INTERRUPTED_TURN` sending Claude a request that nobody asked for in a session with no stored prompt or reply
* Fixed an `awsAuthRefresh` or `gcpAuthRefresh` login that was stopped at its time limit, on cancel or at exit sometimes being treated as a completed sign-in
* Fixed `/rewind` deleting a file that was missing when an edit of it failed and was later put back
* Fixed a Code tab session going back to a worktree it had been moved out of after a restart
* Fixed SessionEnd hooks of plugins loaded from a zip file failing at exit with "Plugin directory does not exist"
* Fixed a queued message being sent without the interrupted tool's result when pressing Esc while a tool was running
* Fixed plugin marketplace adds and updates failing, removing the marketplace or leaving it incomplete when two sessions download it at once
* Fixed the prompt staying on "Pasting…" and ignoring Enter on WSL and Windows when the clipboard never answered
* Windows: Fixed an idle session using a full CPU core after a folder it watched was deleted
* Windows: Fixed tool calls being refused at the root of some network and virtual drives
* Fixed Claude Desktop's read-only side chats (for example in WSL sessions) ignoring the language setting
* Remote Control: Fixed high CPU use when the event stream kept rejecting fresh credentials, and a Stop from another device applying a second time after a running session reconnected
* Fixed lines going missing from terminal scrollback outside fullscreen mode in long sessions, and above a tall permission prompt on Windows or with reduced motion
* Fixed subagents in Claude Desktop's Code tab being offered task list and wrap-up tools that the app refuses
* Fixed @-mentions in the desktop app's Code tab attaching the wrong file, or none, after Claude changed folder in a command
* Fixed the plan going missing after Rewind in plan mode in the desktop app's Code tab
* Fixed `FileChanged` hooks firing for only one file when several watched files in the same folder did not exist at startup
* Fixed slow typing in the agents view when listed sessions were started with very long prompts
* Fixed high CPU use from file watching: an idle session when files could not be looked at, and `FileChanged` hooks on a folder created after startup or a missing path in a busy folder
* Fixed voice dictation in the agents view redrawing the input line continuously in screen reader mode
* Fixed high CPU use when a `--plugin-dir` mod's folder held many build files that aren't code or JSON
* Fixed memory growing without bound while a hook in `claude -p`, an MCP server or a language server keeps printing large output or notifications without pause
* Fixed agent team inboxes that can't be read or written: messages being lost during a write, and a teammate repeating turns without end
* Fixed `claude mcp add-from-claude-desktop` on WSL finding no servers, or outdated ones, with the packaged Claude Desktop for Windows
* Fixed a workflow script that logs in a tight loop using gigabytes of memory
* Fixed memory growing by gigabytes in long sessions with OpenTelemetry content logging on, most of all while the collector is slow or down
* Fixed memory growth and a freeze at the next turn when a language server republishes diagnostics while the session is idle or running a long command
* Fixed a freeze and high memory use when opening the transcript with Ctrl+O after edits to a file with thousands of IDE diagnostics
* Fixed dictation sometimes not starting, sending the prompt or losing your words when the CLI paused briefly or Space was pressed during transcription
* Fixed tap-mode and auto-submit dictation in `!` mode running your words as a shell command as soon as they were transcribed
* Fixed the model retirement warning being cut off in narrow terminals, and the top of the fullscreen view staying blank after repeated Ctrl+O on tall terminals
* Fixed `claude remote-control` crashing and leaving the computer shown as online when its terminal or output pipe went away while it ran in the background
* Fixed cloud sessions losing their last status and one-line summary after `/compact`
* Fixed rules, skills, commands, agents and output styles with Windows line endings ignoring their header (paths, name) when it held an unquoted colon or glob (anthropics/claude-code#80890)
* Fixed Edit silently dropping the last byte of a UTF-16LE file with an odd byte count: Edit and NotebookEdit now refuse such a file (anthropics/claude-code#105747)
* Fixed the spinner staying on "Running SessionStart hooks…" until the turn ended after a mod's `session.compact` hook replaced an auto-compaction (anthropics/claude-code#106462)
* Fixed a teammate's view going blank while it ran a long command or MCP call
* Fixed deleted tasks coming back when many linked tasks were deleted at once
* Fixed a remote MCP tool running twice when you move a session to the background while a background subagent waits for its task, on servers without custom headers
* Fixed the desktop app and other SDK hosts not being told when some "Always allow" rules could not be saved to their settings file
* Fixed macOS asking to find devices on local networks when a Claude Desktop session on Google Cloud's Agent Platform has no credentials; a server named in `GCE_METADATA_HOST` is still used
* Fixed Claude reporting that a read-only MCP tool returned nothing when its call was skipped after a late permission answer in cloud sessions
* Fixed high memory use when several very large images were read at the same time
* Fixed most prompts typed while Claude was working being lost from history when Claude Code exited before sending them
* Fixed messaging a running workflow agent starting a second copy of it outside the workflow
* Windows: Fixed `/desktop` and `claude --desktop` sometimes starting Claude Desktop without showing its window
* Fixed SendMessage misleading Claude about agent teams: a busy teammate or lead reads a message when its turn ends, and a lead with no teammate needs it sent to `main`
* Fixed some cloud sessions being listed as offline Remote Control sessions when messaging between sessions
* Fixed some messages sent to a cloud or Remote Control session failing during a short service pause: Claude Code now waits up to a minute and tries again
* Fixed streamed responses ending in a decompression error behind some proxies
* Fixed a crash on Windows on machines running some security software
* Fixed requests on Google Cloud's Agent Platform hanging when a Google Cloud credential's executable is missing or is killed
* Fixed Claude asking more questions, like which design system to use, after you answered questions for a new artifact
* Fixed cloud sessions warning that a plugin marketplace couldn't be fetched when no plugin you have enabled from it is missing
* Fixed a freeze when Grep matched many files while Read deny rules were set
* Fixed a freeze when a gateway's 400 error about an image or PDF quoted the whole request back
* Fixed the desktop app's Code tab looking idle after `/goal` in local, SSH and WSL sessions
* Fixed Claude Desktop's Code tab showing no notice until a reload when a background command or agent finished while Claude was idle
* Fixed git summaries naming a flag value or punctuation as the merged branch, and reporting a pull request as merged or closed when it already was
* Fixed background requests such as prompt suggestions, `/btw` and `/recap` sometimes consulting the advisor on Opus 4.8, Sonnet 5.5 and later models
* Fixed cloud Cowork sessions reporting a saved file when Write, Edit or NotebookEdit named a connected folder by its mount path
* Fixed Bash edit diffs on Linux missing changes in a folder that a command removed and re-created
* Fixed `/autofix-pr` messages that said to stop a cloud session: they now say to archive it, and Esc while one starts says it may have started anyway
* Fixed the terminal freezing on Linux when a command removed, moved or created many folders in a large git repository
* Fixed a doubled pause after sandboxed commands on Linux in large git repositories
* Fixed `/reload-plugins`, `plugin marketplace add` and most background updates installing only one of a plugin's optional dependencies in the first session on a new machine
* Fixed a plugin skill name running a different skill from one session to the next when two skill folders get the same name, and added a `/plugin` warning that names the folders
* Fixed tool descriptions sent to the model (like Bash's auto mode wording) staying stale after a mode or settings change; they now refresh when the main conversation compacts and on `/clear`
* Fixed high memory use in Code Mode when its code made many calls with large MCP results or command output, while it ran and after it ended
* Fixed internal text showing in apps after a restart with several background commands, after a failed turn, and when a skill starts over Remote Control
* Fixed Bedrock sessions signed in with `aws login` running `awsAuthRefresh` again or reporting an expired session after a token refresh
* Self-hosted runner: Fixed `git fetch` and `git push` in a long-running process failing after a session token refresh; a wrapper must expose the token file's folder, not a copy or single-file mount
* Fixed a bare `@` hiding file suggestions after `/code-review` or another named subagent had run; type a first letter to complete a subagent's name
* Fixed ctrl+r history search missing text with decomposed accents, kana or Hangul, such as macOS file names
* Fixed a crash in fullscreen mode when many long tool results collapsed at once, such as after turning verbose output off
* Fixed ctrl+x tab switching to a hidden panel instead of focusing the one on screen when several panels are open
* Fixed `claude remote-control` showing nothing in its terminal when a session holds, releases or drops a message from another session or a script
* Fixed an SDK host's settings save overwriting a fresh edit of the same settings file when the host's own ConfigChange hook allowed that edit
* Fixed high CPU use in idle sessions when a settings file links into a very large, busy folder, such as `/nix/store` under Nix or home-manager
* Fixed a shell stuck in your start-up files staying behind on macOS and Linux after Claude Code exited, often on a full CPU core
* Fixed idle background sessions woken by a finished task never being retired, which left their processes running for days
* Fixed `claude remote-control` writing its whole status block every second to a log file or the systemd journal when nothing had changed
* Fixed a crash or freeze when a mod drew a `Code` block in a row beside long text or another `Code` block
* Fixed flashes when a mod draws and answers in time (100 ms; 16 ms for prompt text): blank rows, spinner or turn summary, a finished tool row shown as running, and prompt text shown without its colors
* Fixed a `$BROWSER` that stays in the foreground being closed after ten minutes or when Claude Code exits
* Fixed a mod's `CodeBlock` drawing being lost to scrollback, or a sent prompt staying hidden, when a reply has more blocks after the code fence
* Fixed `cwd` on a mod's `$.agent.spawn` being ignored: the subagent now runs in that folder, or the spawn is refused with a reason
* \[VSCode] Fixed "Resolve in Terminal": for screen reader users it opens Claude Code in screen reader mode with the keyboard in the terminal, and open notifications no longer cover its choices
* \[VSCode] Fixed "Sign in again" opening the sign-in screen while the logout was still running, which could remove a new sign-in
* \[VSCode] Fixed an agent's transcript showing nothing when its file is gone, and losing tool calls and results when the agent made several calls in one reply
* \[VSCode] Fixed the panel staying unstyled after the editor was closed while the panel was first loading
* \[VSCode] Fixed a click beside a dialog dropping typed text, Escape in a diff dialog's Find box or menu closing it all, and paste, or undo before typing, changing the message draft behind most dialogs
* \[VSCode] Fixed "rule not found" when removing a hand-written permission rule such as `Bash(*)`
* \[VSCode] Fixed the MCP servers dialog missing claude.ai connectors when opened right as Claude starts, and taking the keyboard from the editor after a slow load
* \[VSCode] Fixed command rows giving no sign when you, a hook or a plugin changed the call before it ran
* \[VSCode] Fixed Account & Usage showing "Anthropic Console" for an auth token
* \[VSCode] Fixed the plan card asking "Accept this plan?" when Claude wrote no plan
* \[VSCode] Fixed bookmarks being lost when you rewind or fork a session
* \[VSCode] Fixed `@terminal` mentions of a background terminal sending no output in remote windows
* \[VSCode] Fixed the browser banner saying "Browser connected" after turning on Claude in Chrome with no browser open
* \[VSCode] Fixed the conversation moving or stopping short of its end, behind the message box or a permission prompt, after zooming, opening a menu, answering No or opening folded tool calls
* \[VSCode] Fixed a feedback report being lost when sending fails, and the sandbox pattern being cleared when saving fails
* \[VSCode] Fixed the sign-in screen's start error blinking, showing twice and staying after the sign-in, and made its errors announced to screen readers
* \[VSCode] Fixed `/focus` answering that it isn't available, and the slash command list showing an internal command and ranking `/usage-credits` before `/usage`
* \[VSCode] Fixed the diff tab of a pending edit staying as an error page after reloading the window
* \[VSCode] Fixed tool calls with a wrong-typed input showing "Something went wrong" in place of a failed row, and crashing the panel from an agent's card
* \[VSCode] Fixed plugin panes and pop-ups: status lines changing places at each update, a new pane opening behind one whose pressed control went away, and tall pop-ups opening past their title
* \[VSCode] Fixed the message box: the microphone button ignoring Enter and Space, a command's argument hint going away after Tab, and empty files being left out without a notice
* \[VSCode] Fixed the Orca screen reader on Linux staying silent for replies and errors longer than 1,000 characters
* \[VSCode] Fixed the agent map: cards showing an earlier run's report as a stop reason, raw JSON or a raw tag, and rows reordering while open; added Claude Code's notes on a sub-agent's report
* \[VSCode] Fixed a cloud session opened in VS Code repeating earlier API errors to Claude as its own replies
* \[VSCode] Fixed the message box not taking keyboard focus after switching back to a Claude tab in a remote window
* \[VSCode] Fixed one cause of being signed out after opening a window on a slow connection: the login renewal now gets up to 25 seconds to finish
* \[VSCode] Fixed a background agent's message in auto mode opening with text meant for Claude instead of its report
* \[VSCode] Fixed Yes on an edit's permission prompt dropping changes made in the diff tab when the editor took between 10 and 30 seconds to respond
* \[VSCode] Fixed a `/loop` with no interval ending silently when its session stopped or restarted with the window open: the chat now says so, and how to start it again
* \[VSCode] Fixed copying an svn or diff -u patch from a code block with no language dropping its last newline, which made git apply refuse it
* \[VSCode] Fixed the banner that suggests switching to the terminal showing while the Use Terminal setting is already on
* \[VSCode] Fixed key bindings for Accept and Reject Proposed Changes doing nothing when they have an empty `args` field
* \[VSCode] Fixed chat rows showing wrong words: Grep and Glob counts, "Thinking..." after a stop, "No response requested." on reopening, whole paths on Windows, and color codes in slash command output
* \[VSCode] Fixed the panel showing "Something went wrong" when `model` in settings.json is not a string
* \[VSCode] Fixed the MCP servers dialog staying on "Connecting…" until reopened when a server connected or failed within about a minute
* \[VSCode] Fixed `/plugin` running the `/plugin-authoring` skill instead of opening Manage plugins
* \[VSCode] Fixed the Modes menu and the auto mode card being cut off in a narrow or short panel, and long questions from Claude opening scrolled past their first lines
* \[VSCode] Fixed chat links opening a similarly named file when the exact name exists, and multi-line edit links opening at the top of files with CRLF line endings
* \[VSCode] Fixed the chat panel freezing for about 5 seconds on each large edit, in most chats; a very large diff can now show whole lines as changed
* \[VSCode] Fixed the first message running on the first model when two were picked in a row while Claude was still starting
* \[VSCode] Fixed replies that finish while the VS Code window is in the background getting no unread mark
* \[VSCode] Fixed the session list missing sessions started in Claude Desktop or a terminal until the window was reloaded
* \[VSCode] Fixed Claude tabs that share a chat title not reopening after Restart Extensions; this works from the next update on
* \[VSCode] Fixed the Learn Claude Code checklist missing after signing in from the panel, its pop-up being cut off in a narrow side bar, and some of its steps only ticking after a window reload
* \[VSCode] Fixed Option+Enter (Alt+Enter) sending your message instead of adding a new line
* \[VSCode] Fixed teleported sessions: a cancelled teleport offering no branch, the branch notice returning after a checkout or a manual switch, lost titles, and file links not opening the local file
* \[VSCode] Fixed a message with `@browser` being lost when Claude in Chrome could not connect or its install notice was left unanswered
* \[VSCode] Fixed the restart notice disappearing after closing Manage plugins when plugin options were saved
* \[VSCode] Fixed Claude Code restarting and re-running SessionStart hooks in a new chat with GitHub Copilot Chat on and OpenTelemetry export off, or when an extension sets a variable to the same value
* \[VSCode] Fixed some newly opened panels ignoring early clicks on permission prompts and updating only once a second
* \[VSCode] Fixed `/model` closing the model picker without a word while Claude is working
* \[VSCode] Fixed a repeat click replacing or removing something: a second plugin uninstalled, an MCP server disabled, a code rewind or removal confirmed, or a style file replaced
* \[VSCode] Fixed the model button showing the old model again after switching models during a reply
* \[VSCode] Fixed the last letter or paste at four or more cursors being lost when saving a proposed diff right away
* \[VSCode] Fixed Select All and Copy in the chat copying nothing
* \[VSCode] Fixed typing being lost, or stopping the running turn, after a click on the Send or Stop button
* \[VSCode] Fixed a voice dictation error staying above the message box after typing or sending, and not being announced to screen readers
* \[VSCode] Fixed shell output and tool errors spelling out the invisible characters that Persian, Urdu, Hindi, Bengali, Sinhala, Khmer, Lao and other languages need to shape or separate words
* \[VSCode] Fixed a prompt disappearing from the chat when it was sent while the chat was still loading
* \[VSCode] Fixed part of a reply missing from the chat after moving the panel, moving its tab to a new window, or running Reload Webviews while Claude was still replying

**2.1.332**

November 25, 2026

**Added**

* Added skills from MCP servers (beta). They show as `server:skill` in the `/` menu; other skills keep their names
* Added a `PreSkillShellCommand` hook event that can refuse a skill or command's inline shell commands as it loads; on 2.1.331 and older, a settings file naming it opens a dialog at start
* Added "Always deliver" to the prompt for held messages from other sessions
* Added a footer line that stays while a flagged message has your session on a different model, until you pick one with `/model`
* Added an OpenTelemetry `assistant_response` event for text Claude sends through SendUserMessage or Cowork's message tool, when response logging is on
* Added a warning in VS Code and Desktop's Code tab when part of a session couldn't be saved, saying how to save it with `/compact`
* Added a notice in VS Code and Desktop's Code tab when a resumed session's earlier messages weren't loaded, as the terminal already shows
* Added your Cyber Verification Program access tier to the startup header, beside the model name when your tier applies to that model and you're signed in with a claude.ai account
* \[VSCode] Added a notification in more cases when closing a proposed diff leaves the edit unapplied, and stopped the diff notifications on a split copy of an answered diff
* \[VSCode] Added a warning when restoring a conversation with `/rewind` in the side bar stops a self-paced `/loop`
* \[VSCode] Added the installed version to the rows of Manage plugins

**Changed**

* Updated computer use on macOS to newer safety rules, so some actions are refused and typing can be slower
* Changed terminal and VS Code sessions moved to Sonnet 5 or 5.5 on Bedrock Mantle, Agent Platform and Foundry to start in auto mode if no mode is set; set `disableAutoMode` to `"disable"` to stop it
* Changed the `sonnet` model alias on Google Cloud's Agent Platform and Microsoft Foundry to Sonnet 5.5, and Foundry's `opus` alias to Opus 5.5; `sonnet` on Amazon Bedrock stays at Sonnet 4.5
* Changed the default model on Microsoft Foundry to Sonnet 5.5: deploy `claude-sonnet-5-5`, or set `ANTHROPIC_DEFAULT_SONNET_MODEL` to a model you have deployed
* Changed `sonnet` and background requests on Google Cloud's Agent Platform to read `VERTEX_REGION_CLAUDE_5_5_SONNET`; with only the `4_5` variable set they go to `CLOUD_ML_REGION` or `us-east5`
* Changed `--model default` and a Default pick to move to an older model when that model isn't available, instead of stopping with an error; in auto mode, only to a model auto mode accepts
* Changed Microsoft Foundry: Claude Sonnet 4, Opus 4 and Opus 4.1 now count as retired, so step-downs stop above them and a pin to one warns that it was retired
* Changed the Claude apps gateway's built-in model list: Sonnet 5.5 replaces Sonnet 4.5 as its second model, and Claude Desktop starts on it where a policy allows no Opus 4.6
* Changed SDK and `claude -p` mid-turn messages to count as the user's where feature flags aren't fetched, as on clouds or with telemetry off, from Opus 4.8 on; mark relayed text `isSynthetic: true`
* Changed `computer-use` to a reserved skill name on Macs with computer use on: your own skill or command of that name stops loading, and a start-up notice says to rename it
* Changed the default OpenTelemetry `service.name` of desktop Code tab sessions to `claude-code-desktop`; update filters keyed on `claude-code`, or set `OTEL_SERVICE_NAME` to keep the old name
* Changed OpenTelemetry `tool_input` to show only the length of text sent through SendUserMessage or Cowork's message tool, unless response logging is on (`OTEL_LOG_ASSISTANT_RESPONSES=1`)
* Self-hosted runner: Changed `CLAUDE_CODE_OAUTH_TOKEN`: its prefix can now end in `oat02-` as well as `oat01-`. Update proxy rules and log scrubbers that match `oat01-`, and mask the whole value
* Changed `claude self-hosted-runner setup` with no arguments on macOS and Linux to ask for the environment key in the terminal before Claude starts, and to hide it as you paste
* Changed Claude Desktop's Code tab on Anthropic's API to ignore default, side-request, alias and subagent model ids not starting with `claude` in your own settings beside a gateway address
* Changed Claude Desktop's Code tab on Anthropic's API to ignore a `CLAUDE_CODE_AUTO_COMPACT_WINDOW` under 200K in your own settings beside a gateway address; use `/autocompact` instead
* Changed plan mode in the desktop app's Code tab and VS Code to ask for approval instead of refusing when no auto mode safety check can judge a command, for plans entered from Manual or Accept edits
* Changed PgUp and Home to go to No on destructive questions, such as `/clear` from an agent's view
* Changed `/feedback` drafts in the terminal to open on Not now, above separate rows to send the report alone or with the transcript
* Changed tap-mode voice dictation to keep the microphone on until 60 seconds without new words or 10 minutes, up from 15 seconds and 2 minutes, then keep the text unsent; the next tap adds to it
* Changed tap-mode voice dictation to stop when you send the prompt, and to stop and say why when you edit it, a panel covers it, or the connection or a separate recorder program is lost
* Changed `/schedule`, permission prompts and `/loop`'s cloud offer to say "cloud scheduled task" instead of "routine" or "cloud schedule"; `/routines` still works
* Changed model switches from the Claude mobile app or claude.ai to keep the effort level you saved for the previous model when none is saved for the new one
* Changed the `hint` a mod's `PromptHint` hook receives to leave out the hint for selected text when the fullscreen footer has a label on its right
* Changed `awsCredentialExport` to time out after 10 minutes instead of waiting forever
* \[VSCode] Changed voice dictation to stop by itself after 60 seconds without recognized speech or 10 minutes, up from 15 seconds and 2 minutes, so the microphone can stay on longer
* \[VSCode] Changed voice dictation to stop, and say why, when the microphone stops sending audio or the panel stays hidden

**19 improvements**

* Improved `claude plugin marketplace add` on Windows to wait and try again in some cases when another program, such as a virus scanner, briefly holds the downloaded files
* Windows: Improved stability on some company PCs, where Claude Code could exit with no output shortly after start
* Improved computer use setup: the Screen Recording permission prompt can now restart Claude Code and resume the chat
* Improved computer use to take less context until Claude uses it
* Improved the error when a proxy or gateway cuts or damages a compressed response: a turn now ends in plain words instead of raw "ZlibError fetching" text
* Improved `/context`: shorter output in fullscreen, so the total is less likely to scroll off in a short window, and the legend names its unit once
* Improved peak memory use and speed of `/usage` on machines with many recent sessions
* Improved `/permissions` to refuse a rule that would be skipped at the next start, such as `rm -rf` with no tool name, and to show the reason
* Improved resuming a session in Code Mode: Claude is now told up front that its earlier script variables are gone
* Improved Claude in Code Mode to confirm before discarding worktree changes, to read artifact files before publishing them, and to update an existing artifact instead of creating a second one
* Improved Code Mode's tool search to show long MCP tool descriptions whole where they fit, as a cut description could lead to wrong calls
* Linux: Improved the Ctrl+V message to name the package to install (`wl-clipboard` or `xclip`) when images can't be read from the clipboard
* Improved recovery for long conversations behind a proxy or gateway with a request size limit, where every message and `/compact` failed with a 413
* Improved Glob speed in large local folders on Windows machines with 6 or more CPUs: folders are walked in parallel, and a search stopped at its time limit now lists what it found
* Improved memory use when resuming a long conversation
* Improved memory use at startup with MCP servers that list many tools
* Improved memory use of `claude -p` and SDK-hosted sessions at the start of a conversation
* \[VSCode] Improved the time it takes to open the Claude panel and long sessions, performance while long replies stream, and the speed of reading diagnostics in very large workspaces
* \[VSCode] Improved commands and one-line output opened in a plain text tab: they now wrap

**93 bug fixes**

* Fixed `claude auth login` reporting `Login successful.` when a claude.ai login could not be saved: it now exits 1 and says what to check, such as a leftover lock file or a full disk
* Fixed Read, @-mentions and compaction hanging on a named pipe that nothing writes to, such as a `.env` mounted by a locked secrets manager; the read now fails after 20 seconds
* Fixed turns ending in "Prompt is too long" after repeated auto-compaction failures when one more compaction at the context limit could have kept them going
* Fixed compaction failing when a summary kept running past the output limit: after three cut-off replies, the last try now asks for a shorter summary
* Fixed a freeze when a permission rule or hook condition with several wildcards was checked against a long command
* Fixed freezes and runaway memory use in most cases while a hook prints output without end
* Fixed a freeze and context overflow when a hook blocks or fails during a turn, or after `/compact`, with a very large log; text over about 50,000 characters is now shortened
* Fixed the terminal freezing, and ignoring Ctrl+C, while a local MCP server floods its standard output
* Fixed a freeze when a prompt or piped input holds an `@` followed by a very long unbroken string, such as minified CSS with an embedded font
* Fixed a long freeze when opening a rewind point after a large tracked file was rewritten
* Fixed SSE MCP servers hanging or refusing every tool call after their event stream was cut and came back on a new endpoint or not at all, until reconnected by hand
* Fixed Remote Control showing a session in the desktop app, VS Code or the Agent SDK as running while it waited there on a dialog or an MCP server's question
* Fixed a usage limit being reported as reached to Remote Control, IDE and SDK clients after it had already reset
* Fixed CLAUDE.md and rules files being sent to the model a second time, in most cases, after a session moves into a worktree under `.claude/worktrees` with EnterWorktree or is resumed there
* Fixed tool calls that never ran being counted as done in a claude.ai chat's summary line after you declined a permission prompt in a session that had restarted
* Linux: Fixed the Bash edit diff showing an unchanged symlink as edited after Claude had read the file through it
* Fixed resuming a session and `/stats` freezing for seconds when a transcript holds many damaged lines
* Fixed a family name such as `sonnet` in `--fallback-model` being dropped when `availableModels` allows only an older version of it
* Fixed keys lagging for seconds while `/stats` reads large session transcripts, also after the dialog is closed, and with debug logging on while a language server floods its stderr
* Fixed a session failing when the cloud refused its default model and an `availableModels` list that isn't enforced named neither it nor an older model of that family
* Fixed an enforced list of older models failing on Google Cloud's Agent Platform and Foundry when the first is refused: it now steps down to the next in that family, if listed newest first
* Fixed `opus` failing on Bedrock, Google Cloud's Agent Platform and Foundry behind a gateway that refuses a model in its own words: it now steps down to an older model that answers
* Fixed the start-up model upgrade offer on Bedrock and Google Cloud's Agent Platform naming a model that your `availableModels` list leaves out
* Fixed Bedrock sub-agents failing when your account lists no profile for their model in the parent's region: they now use the model's own profile, which can be outside that region
* Fixed Foundry sessions leaving a model family when an admin's list blocks the version `sonnet`, `opus` or `haiku` points to: they now use its newest allowed version under a built-in or mapped name
* Fixed the `sonnet` alias on Bedrock Mantle resolving to Haiku 4.5: it now means Sonnet 5, not Sonnet 5.5, and an account without Sonnet 5 gets an error, so enable it first
* Fixed Ctrl+C at the prompt starting a new turn, and a double Ctrl+C not exiting, when a background agent it stopped had an unread subagent report
* Fixed `/install-github-app` ticking a workflow again after going back with Esc
* Fixed dictated text past 10,000 characters being lost
* Fixed raw "JSON Parse error" and "The operation was aborted." API errors when the non-streaming retry got a broken response or was interrupted
* Fixed Esc not stopping computer use between actions on macOS when Claude Code's window or an app you allowed is in front; an Esc meant for that app's popup now stops computer use instead
* Fixed a rare hang when a helper command, such as an API key helper, ran past its time limit
* Fixed selecting text in fullscreen pushing the footer's right-hand label onto a second row, which moved the text under the mouse and could copy the wrong line
* Fixed a PreToolUse hook's reason for asking not showing on terminal Read, Grep, Glob, Edit and Write prompts (anthropics/claude-code#102892, anthropics/claude-code#105343)
* Fixed `temp_*` folders piling up in `~/.claude/plugins/cache` when a downloaded plugin couldn't be copied into place
* Fixed `--effort` being ignored when starting an interactive session with `--environment` while `CLAUDE_CODE_EFFORT_LEVEL` is set to the same level
* Fixed headless and cloud sessions reporting a foreground fork's Agent call as finished the moment the fork started
* Fixed local MCP servers seeing a new session ID after a Remote Control session's process restarts
* Fixed idle compaction being skipped for subscribers still well under their weekly limit
* Fixed an @-mentioned text file with an extension being silently dropped when even its first 2,000 lines exceed the read limit; Claude is now told its size and how to read it
* Fixed the plugin "not cached" error pointing to `/plugin` instead of `/reload-plugins`, the command that reloads plugins
* Fixed self-hosted runner sessions failing their first clone under Anthropic-managed git when the machine's git config has an `includeIf "gitdir:"` or (git 2.44 to 2.46) `"onbranch:"` section
* Fixed replies that start with phrases like "You've used" or "You've hit your" showing as a red usage limit error
* Fixed a resumed conversation sometimes missing its last messages after a crash or kill on Bedrock, Google Cloud's Agent Platform, Foundry and other third-party providers
* Fixed NotebookEdit saving an invalid notebook when an edit changes a cell's type; turning a cell with attachments into code is now refused
* Fixed a long README in a design system moved from standalone Claude Design losing its list of files to load when Claude starts a deck or design
* Fixed MCP tool calls failing with "malformed task handle" when the server's task ID is longer than 128 characters; IDs of up to 1,024 characters now work
* Self-hosted runner: Fixed `--configure-git` sometimes reporting a hung `git --version` as a git that isn't on PATH
* Fixed task ids being reused and deleted tasks coming back when several tasks were deleted or updated at once, and TaskGet listing completed tasks as blockers
* Fixed stale and repeated rows in the fullscreen Ctrl+R history picker when prompts share a timestamp
* Fixed Code Mode silently skipping a tool call whose input has a list of over 4,096 items, and freezing on a very large typed array in a tool's input, which is now refused
* Fixed Code Mode leaving a message unanswered when it was typed during a command and Esc was pressed before Claude replied; the message now starts a new turn, which a second Esc stops
* Fixed Code Mode not telling Claude when a slow command moved to the background and left its script with empty output, or of the time limit on background commands in `claude -p` and the Agent SDK
* Fixed Code Mode sometimes waiting for minutes on a command that had already been stopped
* Fixed a typed slash command's inline shell commands not running in Code Mode after a background script's output arrived
* Fixed Code Mode sessions in the Agent SDK and `claude -p` sometimes losing Claude's last reply on resume after being stopped while a script was running
* Remote Control: Fixed sessions hosted by the desktop app or VS Code showing as idle while /compact runs
* Fixed a session sometimes losing its "needs input" status after a background task's report in Claude Desktop
* Fixed Grep: -o missing an empty match at the end of a file with no last newline, -o with multiline adding an empty line or misnumbering lines in non-UTF-8 files, and -A and -B ignored beside a zero -C
* Fixed unbinding a chord in `keybindings.json` still leaving its first key waiting for a second when it was spelled `meta` and bound as `alt`, or the reverse
* Fixed moving an empty session to the background sometimes failing with "Couldn't load transcript from file"
* Fixed OpenTelemetry reporting a failed `mcp_server_connection` event at each start for a built-in server that isn't turned on for the account
* Fixed Esc not stopping a Bash command while it waited for its file diff in large or slow git repositories, which held the next message
* Fixed pasted links and relative paths ending in an image file name appearing late and swallowing an Enter pressed right after
* Fixed `/mcp reconnect all` and `/mcp disable all` counting a built-in server that isn't turned on for the account
* Fixed interrupting a turn while a mod's `turn.step` hook was waiting showing "user-cancel" as an error instead of "Interrupted"
* Fixed `~/.claude.json` being reported as corrupted when another session was in the middle of saving it
* Fixed web searches failing with an API error when Claude's list of allowed or blocked domains was empty or had duplicates
* Fixed resuming a paused workflow in Code Mode waiting for minutes while other background work was running
* Fixed subagents in Code Mode failing with "Agent stalled" and losing their command when a script ran for more than 10 minutes
* \[VSCode] Fixed Rewind staying on "Checking code changes…" while Claude's process hung at its start
* \[VSCode] Fixed the model picker's arrow keys starting from the wrong row right after it opens, and screen readers not announcing its highlighted model when opened with `/model` or the command menu
* \[VSCode] Fixed the diff view's "Copy deleted line" and "Copy changed line" copying a different line than they name, and a double-click near the bottom copying unasked
* \[VSCode] Fixed the blocked microphone's tooltip being cut off, long addresses running out of Web Fetch rows, usage bars looking full in High Contrast, and a Thinking row jumping away when clicked
* \[VSCode] Fixed a second Logout in the same window reporting success while the first was still running, and added a Show logs button to the error when logout fails
* \[VSCode] Fixed the chat showing no notice when a background command, agent, workflow or monitor finished while Claude was idle
* \[VSCode] Fixed forking a conversation, opening and saving memories, and creating project output styles failing on NTFS drives in VS Code 1.101 and 1.102 on Windows 11 24H2 and later
* \[VSCode] Fixed Web Fetch showing "Fetched from" with a success dot when the site returned an error or a redirect that wasn't followed
* \[VSCode] Fixed the compaction summary showing as your own prompt, and in Rewind and prompt history, after reloading, resuming or forking a compacted conversation
* \[VSCode] Fixed `spinnerVerbs` from Claude Code user and managed settings being ignored
* \[VSCode] Fixed right-to-left text from mods showing its punctuation on the wrong side, and a mod's band or pane filling only part of its width when the panel font has no box-drawing characters
* \[VSCode] Fixed an empty, locked editor pane staying beside the next file or Claude tab after the last Claude tab was closed
* \[VSCode] Fixed a session rename that cannot be saved reverting silently, and screen readers not hearing a session's status, which session is open or which groups are collapsed
* \[VSCode] Fixed a hidden panel's notice not naming the waiting session, Hebrew and Arabic questions reading out of order, and a question cut off when Claude's process ended showing only a red dot
* \[VSCode] Fixed a sign-in that failed with no error message returning to the sign-in screen with nothing shown, and an authentication error still looking current after you signed in again in that tab
* \[VSCode] Fixed the chat moving when a menu opened over some banners, and an agent's tool call count shrinking in long sessions; it now shows how many of the calls are listed
* \[VSCode] Fixed most links to files without an extension, to folders, and with a line and column doing nothing
* \[VSCode] Fixed queued messages and attached files showing in reverse order after a conversation was reopened
* \[VSCode] Fixed a question that ended in an error showing "Something went wrong" when its stored result had no text
* \[VSCode] Fixed redacted thinking showing as "Unsupported content type"
* \[VSCode] Fixed the message box not underlining the word that an input method (IME) is composing
* \[VSCode] Fixed a held Up key replacing an unsent message with an earlier prompt, and Down not bringing the message back after the recalled prompt got a new line or was cleared
* \[VSCode] Fixed `/model` completed with Tab sometimes switching the model, and closing the model picker right away when nothing is running

**2.1.331**

November 23, 2026

**Added**

* Added Code Mode support in terminal sessions on Amazon Bedrock, Google Cloud's Agent Platform, Microsoft Foundry and Claude Platform on AWS
* Added `oidc.groups_jsonpath` to the Claude apps gateway, to read groups from the matching entries of a list of objects with a small subset of JSONPath (RFC 9535)
* Added an API connectivity section to `claude doctor` that reports whether the API can be reached, with the HTTP status or the error, or says why it wasn't tested
* Added a notice when tap-mode voice dictation stops by itself, after 15 seconds without recognized speech or at its 2-minute limit
* Added `CLAUDE_CODE_DISABLE_RESPONSE_COMPRESSION` to ask for uncompressed model responses behind a proxy that cuts compressed ones off; not advised yet for self-hosted runners or Remote Control
* Added `CLAUDE_GATEWAY_IDP_CONNECT_BY_HOSTNAME=1` for Claude apps gateways: with `oidc.use_proxy: true`, sign-in requests hand the proxy an `https` IdP's hostname even with `NO_PROXY` set
* Added `gen_ai.usage.*`, `gen_ai.response.model` and `gen_ai.operation.name` to `claude_code.llm_request` trace spans; `gen_ai.usage.input_tokens` includes prompt cache tokens
* Added `optionalDependencies` to plugin manifests: plugins that install with the plugin listing them and can be disabled or uninstalled on their own
* \[VSCode] Added a warning and a link to the revoke page when you log out and the request to revoke your claude.ai login isn't confirmed
* \[VSCode] Added a notice before sending a very large selection or attached text file, and advice under "Prompt is too long" that names the large part and what to do next
* \[VSCode] Added "Add Cell to Chat" to the notebook cell menu, which attaches a cell with its outputs or error
* \[VSCode] Added "Fix with Claude Code" as a quick fix for errors and warnings and to failed tests in the test peek and the Test Results view, which puts the problem into the chat box
* \[VSCode] Added "Add to Chat" to the right-click menu of changed files in the Source Control view
* \[VSCode] Added "Resolve Merge Conflicts" to the editor title of a file with merge conflicts and to the Merge Changes group in Source Control

**Changed**

* Changed the questions for stopping auto-connect in `/ide` and for `/clear`, `/compact` or `/rewind` in a subagent's view to list Yes first; they still start on No, so Down then Enter now answers No
* Changed what a `PermissionDenied` hook's `retry: true` tells Claude: make the refused call again only if you asked for that call
* Changed in a future release, on or after November 30, 2026: plugin marketplaces in managed `extraKnownMarketplaces` will auto-update by default. To opt one out, set `"autoUpdate": false` on its entry
* Windows: Changed start-up with managed settings in the registry: check them before upgrading, as an `HKLM` policy outranks `managed-settings.json` and a broken value can stop the start
* \[VSCode] Changed saving a proposed diff to accept it only after you click or type in its proposed (right) side; a notification says when a save is refused or a close with Save applies nothing
* \[VSCode] Changed diffs from a terminal session to open without moving keyboard focus, and beside a file with unsaved changes; to answer, click Accept or use the terminal
* \[VSCode] Changed permission cards to show only Yes and No when `allowManagedPermissionRulesOnly` is set and the card would offer an allow rule; key 2 on those cards now answers No
* \[VSCode] Changed a Claude tab to ignore Enter and show a notice when its Find box has lost the keyboard

**18 improvements**

* Improved typing speed in screen reader mode, most of all in long sessions
* Improved start-up time: a session started soon after another no longer waits for the model list, and one outside a git repository without `.claude/settings.local.json` no longer waits on git
* Windows: Improved the speed of the first Bash command in a session on machines with no custom shell start-up files
* Improved the plugin auto-update notice to name plugins it newly installs as dependencies, separately from updated plugins
* Improved Code Mode tool search to show more of an MCP tool's description, with its limits, formats and defaults
* Improved the Console sign-in link shown by /login and `claude auth login --console`: it is now much shorter
* Improved Claude's list of your artifacts: it now marks web pages, so Claude is less likely to try opening one with the Claude Docs connector
* Improved the folder trust prompts in short terminals: fullscreen `/cd` and `/add-dir` show their choices in fewer rows, and the prompt at launch keeps the folder path in view when it has many warnings
* \[VSCode] Improved the time to the first reply in a new folder when the Python extension is installed and the folder has no Python
* \[VSCode] Improved the sign-in screen to say when it opened because a request was refused
* \[VSCode] Improved the speed of opening, restoring and switching back to long conversations, most of all with many file edits or where git is slow
* \[VSCode] Improved responsiveness in long chats: smooth typing and large file writes while a reply streams, faster permission prompts, and far less freezing on send with accessibility support on
* \[VSCode] Improved startup and memory use: the panel and new chat tabs open faster, a first message in a new tab is answered sooner, and on Pro and Max plans the folder trust dialog comes up sooner
* \[VSCode] Improved speed in remote windows (SSH, WSL, containers): the panel starts, replies appear and sessions reopen faster
* \[VSCode] Improved the time to a response for the first message after a chat has been idle for a few minutes on a machine that is low on memory
* \[VSCode] Improved how fast chats start, open from history and come back after a restart on slow or antivirus-scanned disks
* \[VSCode] Improved how fast diffs appear in reopened conversations, and removed diff menu entries that did not work
* \[VSCode] Improved the @ file menu to list the files of open editor tabs first, the most recently used on top

**95 bug fixes**

* Fixed MCP tool calls hanging for up to 30 minutes on some malformed replies from a local or WebSocket server
* Fixed PushNotification telling a headless run, such as a scheduled one, that the terminal was active in its first minute, instead of saying whether a mobile push was requested
* Fixed `/install-github-app` skipping the repository step after setup warnings when no repository was found, and Esc not going back from its workflow list and sign-in steps
* Fixed one-line tool results cut with no ellipsis in narrow windows, Markdown stars in the Auto mode tab of /permissions, and a hook's reason to stop a forked skill showing twice
* Fixed `/diff` hiding its key hints and not selecting files in windows of 24 to 26 rows, and leaving out files added with `git add -N` in a repository with no commits
* Fixed the first-run theme list showing too few themes in short windows, and /usage and other tall screens coming out garbled there
* Fixed `/bug` in fullscreen hiding its Yes and No answers behind a long report, and Yes staying out of view in very short windows
* Fixed /compact and auto-compact sometimes losing part of the conversation summary when the summary quoted certain XML tags
* Fixed Claude not being told when permission rules on the Agent tool dropped its queued message to a subagent that had already ended
* Fixed a Remote Control message sometimes showing above the reply that was finishing when it was sent
* Fixed Stop hooks that read the transcript missing the last reply in Claude Desktop; SubagentStop hooks now wait for it too
* Fixed turns and subagents failing in cloud sessions, or timing out on long replies elsewhere, when a reply went silent while Claude was still thinking; Claude Code now tries the request once more
* Fixed Esc and Stop waiting about a minute or more when the contents of a cloud or network file that Claude is reading stall
* Fixed Code Mode sessions resumed with `--resume` or `--continue` in another permission mode losing thinking and the prompt cache; one begun in a mode that asks keeps that mode's limits on scripts
* Fixed Code Mode sending a request about every second when a `!` or slash command was typed while a script was running
* Fixed an interrupted or failed plugin update leaving a partial plugin folder that later loaded with skills or other components missing (anthropics/claude-code#102186)
* Windows: Fixed file writes on FAT32 and exFAT drives asking for permission every time in some plugin sessions
* Fixed Claude failing to read a notebook that has a null output or an error output with no traceback
* Fixed a rewind deleting files after a restore had failed
* Fixed auto mode sometimes refusing Claude's call to stop a /loop, which left the next wake-up to fire
* Fixed a Workflow agent's background shells and MCP servers sometimes being left running after it handed back its report
* Windows: Fixed `/desktop` downloading the older Claude Desktop installer, and asking for an update when an older install's folder was left behind
* Fixed `claude plugin install`, `marketplace add` and similar commands hanging with no output when managed settings needed an approval that could not be asked for
* Fixed a permission rule on a subagent's model, such as `Agent(model:*)`, blocking Claude's follow-up message to a subagent started on this version with no model named
* Fixed PermissionRequest hooks not saving `Skill(name:*)` allow rules outside local settings
* Fixed "Ask your admin" asking to raise your own limit when your team's pooled group budget blocked you, and saying "Request sent" when an admin had approved your request in the last few minutes
* Fixed Code Mode losing the middle of a long script output; Claude now gets a path to the uncut text (anthropics/claude-code#111373)
* Fixed hold-to-talk dictation stopping early and losing words when Claude Code was busy
* Fixed Code Mode with `--bare` not telling Claude what its scripts can call
* Fixed a crash when a custom API endpoint returned a tool call with no tool name; the call now fails with an error and the session continues
* Windows: Fixed a possible crash when the machine is almost out of memory
* Fixed the CLI freezing on some replies, and quoted text sometimes going missing or showing twice
* Windows: Fixed Claude Code refusing to start when managed settings in the registry contain non-ASCII characters such as Japanese (anthropics/claude-code#93280)
* Windows: Fixed Remote Control clients showing no steps for a new subagent
* Fixed @-mentions written as `@file#10-12` attaching the whole file instead of those lines
* Fixed Claude misreading a pasted artifact invitation link; it now asks you to accept the invitation and paste the artifact's own link
* Fixed sandboxed Bash commands sometimes failing to start on a full temp disk, for sandboxes whose file rules keep commands out of the temp directory
* \[VSCode] Fixed raw tags for selected code under a reworded prompt, the mode button flashing Manual, the slash menu hiding its highlighted row, a broken sign-in image, and a blinking Accept/Reject bar
* \[VSCode] Fixed a forked conversation overwriting the original conversation's plan file; a fork or rewind that can't copy the plan now shows a warning
* \[VSCode] Fixed voice dictation saying no speech was recognized when its connection closed or never opened; it now says the connection was lost or couldn't connect
* \[VSCode] Fixed an unsent side question being lost when its panel closes
* \[VSCode] Fixed Escape stopping Claude after renaming a session, and typing going nowhere after closing the session history with Escape
* \[VSCode] Fixed Rename, Mark as Unread and Add to Group saying "still connecting" on a tab that resumed a session from its history
* \[VSCode] Fixed wide tables and long paths cut off, long errors hiding their close button, errors out of view in the Add MCP server form and Chrome dialog, and plugin pictures ignoring the editor theme
* \[VSCode] Fixed later prompts and the message box covering the Rewind code dialog, and focus jumping from "Never mind" to "Rewind" when it finishes checking files
* \[VSCode] Fixed the command menu keeping an earlier match highlighted while you type more in its filter, so Enter could run the wrong row
* \[VSCode] Fixed the @ menu showing "No files found" before its first search results arrived, or when it couldn't search all files of a very large workspace, which it now says
* \[VSCode] Fixed Escape stopping Claude at a Remove or Delete confirmation in MCP, Hooks and Memory dialogs, on a side question panel's button or link, and on the Bookmarks button with its panel open
* \[VSCode] Fixed empty boxes showing instead of the + and − signs in diffs (anthropics/claude-code#73069)
* \[VSCode] Fixed the chat no longer following Claude's reply after the panel was resized, or hidden and shown again
* \[VSCode] Fixed a chat left in bypass permissions mode reopening in Auto mode instead of your initial permission mode when settings disable bypass
* \[VSCode] Fixed the chat panel freezing on some CSS code blocks and diffs
* \[VSCode] Fixed the context usage indicator disappearing after an API error, "Prompt is too long", or a slash command
* \[VSCode] Fixed a message queued behind a queued /clear being lost
* \[VSCode] Fixed Manage Plugins losing its search box or showing no message when a search has no match, and not saying that the list of available plugins failed to load
* \[VSCode] Fixed proposed changes to notebooks and files with a custom editor opening in a tab with no Accept or Reject that stayed open after the answer
* \[VSCode] Fixed the spend limit message telling Team and Enterprise members to run `/usage-credits`, which can't send a request to their admin from the panel
* \[VSCode] Fixed a written message being wiped by Tab on a command in the "/" button's menu or by a click on an onboarding suggestion
* \[VSCode] Fixed Claude continuing to edit files after you rewind code while it is working
* \[VSCode] Fixed typed text being lost after /tasks, /copy, /export, a skipped /feedback, or /plan while already in plan mode
* \[VSCode] Fixed the question card dropping a typed "Other" answer on Ctrl/Cmd+Enter, and sending the word "Other" when nothing was typed
* \[VSCode] Fixed the panel showing "Something went wrong" for a conversation in which a gateway sent a tool call with no name
* \[VSCode] Fixed unsaved changes being missed, and Claude's edit being overwritten by the next save, in a folder opened through a symlink
* \[VSCode] Fixed @-mentions attaching nothing, or another file of the same name, after Claude changed folders with `cd`
* \[VSCode] Fixed the arrow keys replacing typed text with an old prompt while selecting, and dropping edits to a recalled prompt
* \[VSCode] Fixed an @-mention added while a permission prompt was open being lost
* \[VSCode] Fixed shortcuts such as Ctrl+1, Alt+1 or Ctrl+Space answering an open dialog, which could restore files in the rewind confirmation or switch the git branch
* \[VSCode] Fixed prompts that start with a file path or code comment being sent without the selected code and having no fork or rewind menu
* \[VSCode] Fixed file links in the chat ignoring your editor associations for files in the workspace, except notebooks (anthropics/claude-code#81482)
* \[VSCode] Fixed selected lines staying attached to your next message after their file's tab was closed
* \[VSCode] Fixed new sessions starting in Edit automatically after pressing Shift+Tab through it to reach Plan mode
* \[VSCode] Fixed an edited command on the permission prompt running without the line breaks that were typed or pasted into it
* \[VSCode] Fixed a newly opened Claude tab not focusing its message box, or taking the keyboard late from the terminal or command palette and sending the typed text as a prompt
* \[VSCode] Fixed Alt+K line ranges such as `@app.ts#5-10` sending the whole file, or its first 2,000 lines, instead of the selected lines
* \[VSCode] Fixed diff tabs opening out of order when several subagents wait for approval, and a later edit to the same file cancelling an earlier one
* \[VSCode] Fixed Enter rewriting a message or running a menu action when a `/word` such as the path `/api` stands beside other text, and running a typed slash command without its arguments
* \[VSCode] Fixed Electron apps and extension tests failing to start from Claude, a hook or an MCP server; a wrapper, hook or server that runs VS Code as Node must now set `ELECTRON_RUN_AS_NODE=1`
* \[VSCode] Fixed Claude not being told when you reject part of a proposed edit or change it in the diff view before accepting
* \[VSCode] Fixed Escape on a permission prompt sending a half-typed instruction to Claude instead of cancelling
* \[VSCode] Fixed Ctrl+J and Ctrl+O in the chat also opening VS Code's terminal or Open File dialog on Windows and Linux
* \[VSCode] Fixed the @ menu inserting the wrong file on a quick Tab or Enter, and Enter not sending a prompt that ends in an @word with no matching file
* \[VSCode] Fixed new Claude tabs staying blank and the side bar failing to load after closing a tab while Claude was still starting
* \[VSCode] Fixed a quick double click in the panel pressing a button or row that appeared after the first click, or starting a second compaction from the context usage circle
* \[VSCode] Fixed switching models failing with "Settings file is not valid JSON" when settings.json is empty or starts with a byte order mark
* \[VSCode] Fixed memory growing with each fork or rewind of a long conversation until the window was reloaded
* \[VSCode] Fixed plan comments not showing on the plan approval card in Focus view
* \[VSCode] Fixed file links without a line number moving the cursor of an open file to line 1
* \[VSCode] Fixed a missing notification when a conversation running behind another one in the same panel needs a permission or an answer
* \[VSCode] Fixed Manage Plugins not loading when Claude Code is slow to start or fails to start, so a plugin that blocks startup can be turned off
* \[VSCode] Fixed proposed diffs showing and saving garbled non-ASCII text when `files.encoding` is not UTF-8
* \[VSCode] Fixed approved edits and writes saving right-to-left marks as literal `\u200F` escapes on lines with Hebrew, Arabic or Persian text
* \[VSCode] Fixed a model pick being ignored for the next message when Claude's process had ended or was still starting
* \[VSCode] Fixed Rewind showing "No active session" after Claude's process had ended
* \[VSCode] Fixed typing @ leaving a helper process running per tab when no browser is connected, except when Claude in Chrome's service can't be reached
* \[VSCode] Fixed the session list opening every transcript at once, which stalled the editor's extensions and could leave sessions out in projects with many sessions

**2.1.330**

November 20, 2026

**Added**

* Added sign-in to organizations managed in Anthropic's Enterprise Admin Console: after `claude auth login`, Claude Code applies the organization's settings and uses its cloud provider or gateway
* Added easel, a built-in mod that draws charts when asked and under MCP metrics results, on Pro, Max and, where available, Team and Enterprise on macOS and Linux; turn automatic charts off in `/config`
* Added `CLAUDE_CODE_FULL_SIGN_IN_LINK=1` to print the full sign-in link, if the short one shows an error or a script reads values from it
* Self-hosted runner: Added `--start-dir` / `SELF_HOSTED_RUNNER_START_DIR` to have Claude start its work in a folder of a repository, while settings and hooks load as without it
* Added a notice in cloud and self-hosted runner sessions when a plugin marketplace can't be fetched because its repository isn't one of the session's
* Self-hosted runner: Added a notice when Anthropic-managed git refuses a plugin's own repository, naming the plugin and what to do
* Added `commandPrinted` to `claude plugin install --json` results, true when the plugin's install command wrote to stderr, and `commandFailed` when it exited with an error, was killed or timed out
* Added `claude_code_self_hosted_runner_order_to_registered_seconds` to the self-hosted runner's `/metrics`: seconds from work order issued to registration accepted, on orchestrator-spawned runners
* Added `claude_code_self_hosted_runner_order_to_first_session_seconds` to the self-hosted runner's `/metrics`: seconds from work order to first session handed over, on runners started for a session
* \[VSCode] Added `/fork` to fork a conversation after its last reply (anthropics/claude-code#69272)
* \[VSCode] Added `/workflows`, which opens the agent map with running workflows
* \[VSCode] Added the `claudeCode.escapeStopsClaude` setting; turn it off so Escape does not stop Claude (anthropics/claude-code#91536)
* \[VSCode] Added the `claudeCode.pinPrompt` setting to let your message scroll away instead of staying pinned
* \[VSCode] Added the `claudeCode.contextUsageThreshold` setting for when the context indicator shows (anthropics/claude-code#93036)
* \[VSCode] Added a `prompt` argument to the "Open in Side Bar" command for keybindings and extensions
* \[VSCode] Added Move up and Move down to a session group's menu (anthropics/claude-code#98654)

**Changed**

* Reverted 2.1.329's removal of the automatic retry when `max_tokens` exceeds a model's or gateway's limit
* Changed recurring scheduled tasks and `/loop` to run up to 30 days instead of 7 while their session keeps running, and say when they end; tasks made before this release still end at 7 days
* Changed more `rm` commands aimed at the root, home, a top-level folder or the working folder to ask for approval; where nobody can answer, they're refused
* Changed `deniedMcpServers` name entries to hide only the named claude.ai connector, not others at its URL; to block them all, deny its exact URL
* Changed `claude --teleport` in some setups to print the git commands for switching branch instead of running them; with `-p` it exits 1 until you switch
* Changed unrecognized model names containing "sonnet" or "haiku" to use the shorter system prompt, like other unrecognized names; `CLAUDE_CODE_SIMPLE_SYSTEM_PROMPT=0` gives every model the full one
* Changed skills that Claude runs with a `model` setting, other than `context: fork` skills, to leave subagents, forks, compaction and `/recap` on the session's model
* Changed a subagent's model fallback to carry over: agents with no model and forks it then starts run on the fallback, and the agents they start use its Bedrock region
* Self-hosted runner: Changed `spawn-runner` hooks to start while earlier ones still run, up to `--hook-concurrency` per orchestrator (4 by default); set it to 1 if yours can't run beside another
* Self-hosted runner: Changed Bash commands to skip the file diff when nothing needs it, so transcripts can lack it; set `bashEditDiffEnabled` to true in managed settings to get every diff
* Changed self-hosted runners to stop a session's start at once, without trying other runners, when a checkout hook exits with status 108
* Changed prompt hooks to accept model aliases such as `haiku` or `sonnet` in their `model` field
* Changed `/design-sync`'s fallback build of the reference Storybook to use only a Storybook installed in the project
* Changed subagent progress summaries in terminal sessions signed in to a Claude apps gateway to be written from short notes instead of the whole conversation, using far fewer tokens

**14 improvements**

* Improved the claude.ai sign-in link shown by /login, `claude auth login` and `claude setup-token`: it is now much shorter
* Windows: Improved Grep and Glob speed by no longer starting a console host for each built-in ripgrep search on a local path
* Improved the speed of file diffs
* Improved `/config` search: most settings whose name starts with what you type come first, "effort" finds Model, and "dark" or "light" finds Theme
* Improved `/resume`: sessions where you only opened a screen such as `/model` and left are no longer listed
* Improved Reconnect in `/mcp` and `/plugin`: a server's page now stays open, with the cause in view, when the server still fails or needs sign-in
* Improved the error on macOS when sandbox deny lists are too long: it now names the long lists and how to shorten them
* Improved `/plugin` in fullscreen mode: the page of a plugin with errors now starts with those errors
* Improved `/ultrareview`'s cost confirmation on Team and Enterprise plans: it now says how much of your monthly spend limit is left when that is less than a review usually costs
* Improved self-hosted runner sessions on Amazon Bedrock or Google Cloud's Agent Platform to say so when they start on another default model because your account refused the first
* Windows: Improved the error when a session's folder is on a drive Claude Code can't verify: it says why, and whether retrying can help
* Improved Code Mode: Claude is now told how to look at images and PDFs
* Improved Code Mode: after Esc, "Interrupted" now shows under the stopped command in place of a red error
* Improved Code Mode: the terminal freezes for far less time after a subagent's script makes thousands of tool calls

**98 bug fixes**

* Fixed Claude Code freezing for up to several minutes right after compacting a very long conversation
* Fixed WebFetch freezing the session for minutes on some pages, and returning an empty result for some others
* Fixed `ExitWorktree` and the worktree exit dialog deleting a worktree that another running Claude Code session was working in
* Fixed changes to user settings being lost when several Claude Code processes saved them at the same time
* Fixed `--continue` and `--resume` opening an empty session or failing when the last saved message had a missing or invalid timestamp
* Fixed the first prompt after a sleep of two minutes or more waiting three minutes on a connection that had died, on Linux and WSL
* Fixed turns failing with "JSON schema is invalid", and session files growing by many megabytes, when many MCP tools have an input schema that the API refuses
* Linux: Fixed Bash commands waiting seconds and showing no file diff for the rest of a session in slow repositories with large ignored folders such as `node_modules`
* Windows: Fixed Bash commands running slower for the rest of a session after Git Bash took 10 to 60 seconds to start, on machines with no custom start-up files
* Fixed `/rewind` sometimes restoring an older version of a file when two queued prompts, or stacked skills, ran together right after a turn that changed it
* Fixed text and images added when approving a permission prompt being dropped when the approved command or tool then failed
* Fixed MCP resources from claude.ai connectors and plugin servers not being attached when @-mentioned in the terminal's prompt box
* Fixed an MCP server that subagents declare being shut down when one of them finished, while other subagents or the session were still using it
* Fixed Claude in Chrome staying "not connected" after a brief connection problem, even though Chrome was open and signed in
* Fixed terminal sessions on Amazon Bedrock (Mantle) started with no model selected ignoring a pinned Opus model, and still calling an unavailable default model after announcing a fallback
* Fixed the rest of what you were typing being lost when a plan arrived in fullscreen mode
* Fixed claude.ai connectors with different names being dropped when they share a server URL (anthropics/claude-code#101856)
* Fixed plugins going missing from the installed list when several `claude plugin` commands ran at the same time
* Fixed task dependencies and metadata being lost when several task updates ran at the same time
* Fixed incomplete backups of `~/.claude.json` being kept, and displacing good ones, when the disk was full
* Fixed a long pause in Code Mode after code that read hundreds of files in projects with path-scoped rules or Read deny rules
* Fixed the built-in chart tool failing when Claude called it in Code Mode
* Fixed Code Mode ignoring an MCP tool's request to end the turn from a script in auto and bypass permissions modes
* Fixed Code Mode in auto mode dropping earlier thinking and rewriting the prompt cache when a mod added a note after a script loaded a skill
* Fixed Code Mode not restoring a file that a script had read after Esc and `/compact`
* Fixed `/context` undercounting system tools in Code Mode before Claude's first reply
* Fixed a stopped background subagent sometimes not staying stopped
* Fixed Claude still waiting for a background agent that was stopped just as it finished, in sessions run by an app or the SDK
* Fixed background sessions sometimes waking in their previous permission mode after approving a plan
* Remote Control: Fixed the note about background agents ended by a Stop from a phone or the web showing in the terminal as if you had typed it
* Remote Control: Fixed the mobile apps hiding the Diff and pull request buttons, or showing a stopped session as working, after turning it on mid-conversation
* Fixed environment variables written by a SessionStart hook being lost with `claude -p --continue`
* Fixed `claude -p` exiting 0 with no message when its output went to a file on a full disk: it now prints an error and exits 1, though a full NFS export may go unnoticed
* Fixed the system prompt keeping the earlier model's instructions when the model was changed after `/context` but before the first message
* Fixed Claude sometimes replying to its commit attribution reminder and ending the turn early after the model changed mid-turn; it can still happen where managed settings set the PR attribution line
* Fixed Esc not ending an LSP tool call that was waiting for a slow or stuck language server
* Fixed LSP tool calls and diagnostics failing when several calls or edits arrived while a language server was still starting
* Fixed `/mcp` listing plugin servers as built-in: they now stand under "Plugin MCPs", `--mcp-config` and built-in servers under "Other MCPs", and a server's page names its plugin
* Fixed an "MCP server blocked by enterprise policy: easel" warning showing at every start when an MCP allowlist or denylist excludes the built-in chart tool, which stays blocked
* Fixed `/stats` counting new activity in UTC days instead of your local time zone
* Fixed `/ultrareview` failing or reviewing the wrong code after the shell moved into another repository: it now stops and names both folders
* Fixed Grep reporting no matches when the pattern held a line break without multiline mode; it now reports the rejected pattern
* Fixed Jupyter notebooks saved with a byte order mark being reported as invalid JSON by the Read and NotebookEdit tools
* Fixed link reference definitions being dropped from CLAUDE.md and memory files that contain an HTML comment
* Fixed running Monitors keeping the earlier conversation in memory until they end
* Fixed some Claude Desktop sessions on third-party providers, other than scheduled tasks, ending a turn with "Prompt is too long" when a PDF larger than the context window followed a long conversation
* Fixed the choice between two user or project agent files declaring the same name depending on the order the file search listed them
* Fixed `claude daemon logs` never exiting inside a git repository when there is no log file
* Fixed markdown hiding a character or two after bold or italic text when a backslash came before an emoji later in the paragraph
* Fixed Edit refusing some valid hook commands in Claude settings files
* Fixed `Read` with a page range showing both halves of a scanned two-page spread on each of its pages
* Fixed line breaks and class stereotypes missing from Mermaid diagrams in HTML artifacts
* Fixed the Project instructions picker in `/config` showing only one of its four choices in a 24-row fullscreen window
* Fixed a subagent's own subagents and forks running on the plan-mode model in plan mode under `opusplan` or `haiku`
* Fixed WebFetch page summaries ignoring the `/effort` level when a gateway refuses the small fast model
* Fixed `claude -p` on Google Cloud's Agent Platform ignoring `--settings '{"fastMode":true}'` when the model comes from `ANTHROPIC_MODEL` or a settings file; such runs now bill at the fast mode price
* Fixed startup under `forceLoginOrgUUID` being refused after one temporary server error or dropped connection
* Fixed `claude mcp remove` giving no way forward for a claude.ai connector: it now says to turn it off in /mcp or remove it on claude.ai
* Fixed the /mcp "Connect on claude.ai" check saying "not connected" when claude.ai has a connector at the server's URL without its query
* Fixed `/install-github-app` and `/design-login` showing a generic failure for an account on hold instead of the on-hold notice and appeal link
* Fixed a running MCP task being reported as stopped when you move a session to the background; the background session can now follow the task, but not if its server uses stdio or sets headers
* Fixed self-hosted runners ignoring a session until they exited, after its failure report was lost or the session was given back to the same runner
* Fixed self-hosted sessions losing the prompt cache and earlier thinking when the list of repositories a restart couldn't prepare changed
* Self-hosted runner: Fixed tool calls behind a permission prompt vanishing with no result when a new runner took over the prompt, in sessions with telemetry off
* Fixed resumed self-hosted runner sessions starting without their pushed work in large repositories when `--push-outcome-on-release` is set
* Fixed self-hosted runner sessions being shown as working when Claude Code hangs at every start and `--startup-timeout-min` is from 2 to about 6
* Fixed `pkill -f` in self-hosted runner sessions on Linux ending its own shell with exit code 144, or the runner (needs a `pkill` with `--ignore-ancestors`)
* Fixed scheduled tasks on self-hosted runners having no tool to notify their owner when telemetry is off or a third-party provider is used
* Self-hosted runner: Fixed one slow `spawn-runner` hook keeping the orchestrator from claiming sessions for its free slots; it now polls every 4 to 6 seconds while a slot is free
* Self-hosted runner: Fixed a 403, such as an IP allowlist's, logged as a bad secret or token: most such lines now lead with the server's reason, so update log alerts that match the old words
* Fixed self-hosted runners' warn mode for repository settings stopping at the first finding of most kinds: it now goes on, up to 50 for a session, and says if it stops early
* Self-hosted runner: Fixed runners that start on a full disk taking sessions and failing them; they now wait for room and exit 1 after a minute with no session, unless started from a work order
* Self-hosted runner: Fixed a failed start suggesting a retry when the runner's machine had no git credentials; the error now says whom to ask and what to do if the repository is wrong
* Fixed the self-hosted runner's `last_poll_age_seconds` reading 0 while the runner had never polled successfully
* Fixed the notice about a skipped scheduled task that names no organization: it now says to start Claude Code with `--resume`, because `/resume` inside a running session doesn't run the task
* Fixed `claude plugin validate` wrongly warning that a mod's `AbovePrompt` or `AbovePromptList` hook never runs in VS Code
* Fixed `/design-sync` deleting a file it had just uploaded when Claude Design stored that file under a changed name
* \[VSCode] Fixed VS Code opening and focusing its terminal on every prompt of a connected terminal session
* \[VSCode] Fixed copying a code block adding a trailing newline that ran the command on paste (anthropics/claude-code#96976)
* \[VSCode] Fixed holding Enter on `/rewind` restoring files, and a double click on Remove or Delete removing a memory, MCP server or plugin marketplace, without confirmation
* \[VSCode] Fixed Enter on a question card sending your earlier answer instead of picking the focused one, and arrow keys not working after an "Other" answer; answered questions reopen on your pick
* \[VSCode] Fixed a held-down Enter key sending a half-written message or running a typed slash command
* \[VSCode] Fixed Cmd+A, C, V, X and Z not working in the rename box and dialogs on macOS
* \[VSCode] Fixed Ctrl+F and Ctrl+P not moving the caret in the message box on macOS
* \[VSCode] Fixed the Accept and Reject buttons doing nothing on a proposed diff moved to a new window
* \[VSCode] Fixed Accept and Reject Proposed Changes showing over the chat, the terminal tab and other files; they now show only on the proposed diff
* \[VSCode] Fixed a slow-starting Claude tab taking the keyboard away from the file you had gone on typing in
* \[VSCode] Fixed unsaved changes and new problems being missed on macOS and Linux for files whose path contains `#`, `?` or `%20`, such as a `C#` folder
* \[VSCode] Fixed whole-line selections counting one line too many in the selection chip, in @-mentions and in what Claude is told, and file links leaving out the last line of a range
* \[VSCode] Fixed a conversation forked in the panel re-running an old, unanswered prompt by itself after a window reload
* \[VSCode] Fixed a forked conversation running the original conversation's `/loop` schedules a second time
* \[VSCode] Fixed /clear giving no sign that the session still runs without a newly trusted folder's CLAUDE.md and settings
* \[VSCode] Fixed dialogs closing, and losing typed text, when a text selection was dragged past their edge
* \[VSCode] Fixed advisor calls showing as "Unsupported content type" (anthropics/claude-code#73499, anthropics/claude-code#64158, anthropics/claude-code#90471, anthropics/claude-code#73637)
* \[VSCode] Fixed the session list showing no status for the sidebar chat's session (anthropics/claude-code#93898)
* \[VSCode] Fixed the plan preview's Add Comment button vanishing after a fast double click on a word
* \[VSCode] Fixed long lines cut off in the Edit Notebook Cell row, permission rules squeezed in a narrow panel, hard-to-see question card marks, and menus moving the chat after a declined trust prompt
* \[VSCode] Fixed signing in to an account on hold showing a generic failure instead of the on-hold notice and appeal link

**2.1.329**

November 19, 2026

**Added**

* Added a trust dialog warning that says where a folder's hooks are declared
* Added a warning in the conversation, in Claude Desktop and other non-interactive hosts, when hooks in managed settings fail to load
* Added this session's scheduled tasks, `/loop` wakeups, the goal and this conversation's forks to `/tasks`; x stops one after asking
* Added a "Server message" row to a server's page in `/mcp` that shows the JSON-RPC error message of a remote HTTP MCP server that refuses the connection
* Added a "Marketplace auto-update" row to `/status` that names managed marketplaces that get no automatic updates, and why
* Added support for turning on Code Mode while OpenTelemetry events and metrics are enabled; each tool call the code makes sends its events; tracing still keeps it off
* \[VSCode] Added a line above the message box after you decline the trust prompt, with Review trust to bring the prompt back without reloading the window

**Changed**

* Updated computer use on macOS to newer safety rules, so some actions are refused and some apps have less access
* Changed saved scheduled tasks: in new signed-in sessions, most saved by earlier versions need scheduling again, though `--resume` of their own session still runs them
* Changed `/code-review` with no target on most models to review the whole branch against the default branch, and fixed it losing the diff on multi-commit branches
* Changed auto mode to run `git status` less often so most requests wait less in large repositories; a git command that discards changes may be blocked until the working tree is checked
* Changed `/code-review <pr number> --fix`, and `/code-review` given a pull request URL, to stop without reviewing when `gh pr diff` is refused or fails
* Changed 'Exit and stop tasks' to end this session's scheduled tasks so they don't run again on resume, unless you exit while Claude is responding
* Changed some teammate panes to start through /bin/sh, so they may not read shell start-up files
* Changed computer use on macOS to give up on an app launch that has not finished after 30 seconds
* Gateway: Changed the start-up warning shown while `access_control.allow_cidrs` is empty to a notice at every start, boxed in text logs: never expose the gateway to the public internet
* Self-hosted runner: Changed a second host name's clone of the same owner/name to go under `_repos/clones/<host>/` in the base folder; no clone moves
* Self-hosted runner: Changed repositories with unusual characters in their address path to clone anew in a new folder; rules and volumes naming the old one stop applying, and the old clone stays put
* Self-hosted runner: Changed `--repository-folder` to take most folders in the base folder at `--capacity 1` (above 1, one there stops start-up); another repository's session overlapping one is refused
* Changed Code Mode so a PreToolUse hook that errors no longer refuses a script's tool call, as outside Code Mode; set `"onFailure": "block"` on a command, HTTP or MCP tool hook that must refuse
* Changed Code Mode to refuse a script's read of a line range over 256 MiB, which could use gigabytes of memory, and fixed reads of very long lines timing out
* Changed Code Mode to also start when telemetry, nonessential traffic or feature flags are turned off; an administrator can keep it off in managed settings
* Changed Code Mode to run a script that declares its own `log`, `preview` or `sleep`, which it used to refuse
* Changed macOS login renewal to test the Keychain with a `Claude Code-write-check` item
* Changed the `/tasks` header and the footer's background count to one number covering shells, monitors, MCP calls, agents, workflows and scheduled tasks
* Changed Stop and SubagentStop hooks to list a Monitor's script as `monitor`, not `shell`, in `background_tasks`
* Removed 2.1.326's automatic retry at the limit named in a `max_tokens` error; behind a gateway whose model takes fewer output tokens, set `CLAUDE_CODE_MAX_OUTPUT_TOKENS` to that limit
* \[VSCode] Changed Down to stop at the last item of a permission prompt instead of wrapping to Yes
* \[VSCode] Changed command output to show hidden characters and control sequences other than plain colors as symbols, so Persian, Khmer, Lao, Sinhala and Malayalam text can look broken or out of order

**10 improvements**

* Improved the automatic clean-up of old sessions on computers with managed settings
* Improved `/tui` and other in-place restarts to wait briefly for a login refresh, so they are less likely to sign you out
* Improved memory use in long sessions that edit many files, and in long Claude Desktop sessions on macOS and Linux with many large MCP tool results
* Windows: Improved start-up and the first search on PCs where Claude Code's search program starts slowly
* Improved auto mode's handling of a short reply such as "yes" to Claude's question when telemetry is off, behind a gateway to the Anthropic API, or on Microsoft Foundry
* Improved memory use of idle Claude Desktop and SDK sessions after a long turn, and after `--resume` or `--continue` of a session that holds screenshots or large tool results
* Improved how fast a Claude Desktop Code session with Remote Control on is ready for the next message after an answer
* Improved cloud sessions to retry plugins that failed to download at startup
* Improved Code Mode: the terminal freezes for far less time after a script makes thousands of tool calls
* Improved Code Mode: after starting a subagent, Claude now gets the same guidance on waiting as outside Code Mode

**91 bug fixes**

* Fixed `~/.claude.json` sometimes being reset to defaults when a network stall or file lock made it unreadable and cleared during a save
* Fixed repeated sign-outs on macOS when Claude Code could read the Keychain but not save to it. That session now stops at expiry and says why, and other sessions stay signed in
* Fixed `/terminal-setup` corrupting VS Code settings or keybindings files around block comments, and reporting success while losing the Shift+Enter binding where keybindings.json has an unclosed string
* Fixed files accepted through the IDE diff being saved without their last newline, and losing their byte order mark (BOM) when an edit was accepted by saving the diff in VS Code
* Fixed picking a cloud session in `/teleport` replacing your open conversation: the pick now starts a new session, as `/clear` does, and `/resume` brings the old one back
* Fixed `/usage-credits` asking Pro and Max users to log in again after opening the browser, and the link disappearing after 8 seconds if the browser doesn't open and a task stops for usage credits
* Fixed `/usage` saying usage credits are off when they had run out or reached the monthly limit, and `/model` not telling Pro and Max users when that limit blocks a model that runs on usage credits
* Fixed the spend limit menu showing your spend as your monthly limit and wrapping its rows under the pointer in narrow windows
* Fixed a status line script that prints without end freezing the prompt and using gigabytes of memory
* Fixed an empty, frozen screen after approving managed settings while the --resume picker, the trust dialog or another set-up screen was waiting
* Fixed choosing Default in `/model` replacing your saved model with your organization's default when the Default row already showed your saved model
* Fixed an MCP server being signed in again after you cleared its authentication while a token refresh was running
* Fixed background MCP tasks that stalled after a slow reconnect: Claude Code now reconnects most HTTP MCP servers by itself when one is left on an older protocol version
* Fixed PDFs, images and `.docx`, `.xlsx` or `.pptx` files that MCP servers or websites send as `application/octet-stream` being saved as .bin, which kept Claude from reading the PDFs and images
* Fixed `/code-review <pr number>` sometimes reviewing the checked-out branch instead of the pull request without saying so: it now reads the pull request with `gh pr diff`, or says when it can't
* Fixed `/code-review` stopping at a permission prompt, on most models, to look for a `~/.claude/CLAUDE.md` that doesn't exist
* Self-hosted runner: Fixed `--push-outcome-on-release` sometimes deleting a session's branch on the git host
* Fixed Code Mode hiding a script's finished edits and the stopped command after Esc, and losing them on exit
* Fixed a runaway loop in Code Mode filling the machine's memory; it is now stopped at a limit
* Fixed a background agent running on when it was stopped while it was being resumed
* Fixed background shell commands using memory for the earlier conversation until they exit
* Fixed Remote Control using memory for the earlier conversation after a compaction or `/clear` in sessions run by Claude Desktop, IDEs or the SDK
* Fixed Stop not ending a request in Claude Desktop sessions on Bedrock while it waits on a hung AWS credential_process or sign-in call
* Fixed Claude sometimes failing to send you a file on its first try on Opus 4.8 and Opus 5
* Fixed Claude not being told that a connected MCP server's tools could not be loaded, and taking it for a server with no tools, in sessions with tool search
* Fixed `claude mcp login` and `/mcp` saying a service doesn't accept sign-ins from Claude Code when the service's client registration had been retired (HTTP 410 Gone)
* Fixed another case of claude.ai-synced plugin hooks failing with "Plugin directory does not exist" while a session was still running on macOS
* Fixed auto mode asking for manual approval to `rm` a symlink that points outside the working directory or at itself
* Fixed `/sandbox` on Linux listing `allowUnixSockets` entries as allowed: they don't open those sockets there, and `/sandbox` now says so
* Fixed pressing Esc twice to clear a mistyped code ending the sign-in in `/install-github-app`
* Remote Control: Fixed sessions going back to their first effort level after a restart while the app still showed the level you picked (not yet for sessions that start in Ultracode)
* Fixed a removed plugin's MCP server staying connected in headless sessions after `reload_plugins` or when the account's plugin list drops it
* Fixed the Claude Docs connector's tools going missing when a plugin or MCP server at the same address failed to connect, and its error wrongly suggesting `/login`
* Fixed a new skills, commands or agents folder being missed when `--add-dir` names the working directory or Claude Code starts in the home folder
* Fixed sessions started from a pre-warmed process ignoring the `autoCompactWindow` setting in the project's `.claude/settings.json`
* Fixed `CLAUDE_AUTOCOMPACT_PCT_OVERRIDE` staying in effect in a running session after it is removed from settings.json
* Fixed the Agent tool's `effort` parameter being ignored for named teammates in agent teams
* Fixed `/auto-mode-setup` ignoring recent auto mode denials when it scans a project for rules to suggest; it may now offer allow rules from them, and you review each before it's saved
* Fixed a false "Couldn't save this change" warning after adding a permission rule or directory in a subfolder or worktree whose own `.claude/settings.local.json` is unreadable or malformed
* Fixed cloud sessions telling Claude to run a network proxy check after a failed request, which auto mode then blocked
* Fixed headless rewind and fork going ahead while a message sent right after a model change still waited on it
* Fixed Claude not being told when a background task was stopped while a cloud session was restarting
* Fixed `/team-onboarding` reporting a guide as shared on Team and Enterprise plans when the server refused the upload
* Fixed panels and questions being cut off at the prompt in fullscreen, `/help`, history search and the background tasks list losing rows or titles in short windows, and tables wrapping in dialogs
* Fixed resumed sessions showing "Rejected" or "Declined" for edits, questions and plans that were cut off when the session ended
* Fixed `/passes` showing the wrong number of passes after a server error, and offering usage credits for sharing when no guest passes are left
* Fixed `claude --help` output being cut short when piped to another program
* Fixed `/terminal-setup` turning on "Use Option as Meta key" in Terminal.app on macOS 27, and tips there suggesting Option+Enter instead of Shift+Enter
* Self-hosted runner: Fixed setup failing on Git LFS repositories cloned through Anthropic-managed git; sessions now start on pointer files, and `git lfs pull` fetches the content
* Fixed sessions on self-hosted environments not starting from a git remote with an SSH host alias, GitHub SSH certificates or a GHE.com SSH user; an unresolved alias's error gives two git commands
* Fixed remote MCP servers in self-hosted runner sessions staying without tools, or (over https) disconnected, after a timeout or network error
* Fixed self-hosted runner sessions being shown as having stopped responding while Claude Code was still starting
* Fixed Code Mode keeping in memory every large text file that code read, and memory growing each time a background subagent was woken
* Fixed Code Mode stopping a script at its ten-minute limit while an MCP form, an MCP link prompt or a prompt that always asks was waiting for an answer
* Fixed Code Mode scripts receiving a "moved to the background" message as data from most MCP calls over two minutes: the script now waits up to ten minutes, then gets an error
* Fixed mods that list only some tools silently turning Code Mode off; such a mod no longer keeps it off, so use managed settings for that
* Fixed Code Mode ignoring an MCP tool's request to end the turn when the tool was called from a script that Claude waits for
* Fixed a Code Mode script's `let x;` keeping the value that an earlier script gave `x`
* Fixed a Code Mode script's call with no argument failing with a missing-parameter error on tools that need none
* Fixed Code Mode scripts losing access to tools through `tools` in sessions with more than 4,096 tools
* Fixed the `/code-review` findings card often showing "high" for a review that ran at medium, on most models
* Fixed key hints in permission prompts, questions, `/model` and `/rewind` ignoring `keybindings.json`
* Fixed auto-scroll, the PR status badge, the auto-compact warning and the ultracode tag not following the `/config` switches that control them in a running session
* Fixed a custom cancel key not working in `/add-dir`, `/tui` feedback and the save-workflow form
* Fixed arrow keys in the save-workflow form moving the selection in the workflow view behind it
* Fixed `/config` saying nothing, or "dismissed", after changing many settings
* Fixed Read and @-mentions showing one line too many for files that end in a newline
* Fixed `/status` not naming the model that opusplan and haiku use in plan mode
* Fixed `claude doctor` advising a Keychain unlock inside a macOS sandbox, where unlocking can't help
* Fixed the "Jump to bottom" pill staying hidden after copying text and scrolling away, the row under it going blank when its label changed, and quick PageUp presses scrolling too far in fullscreen
* Fixed a screen update sometimes being skipped when memory is low
* Fixed long code blocks losing a blank line and repeating another in scrollback
* Fixed prompt suggestions sometimes showing placeholder text such as `_(no suggestion)_`
* Fixed the line about earlier messages on resume blaming a damaged file when the file was intact
* Fixed characters disappearing from the prompt when its text held a color code that sets several styles and a keyword or command was highlighted
* Fixed `/rename` and `UserPromptSubmit` hook titles in `claude remote-control` sessions not showing on claude.ai and mobile
* Fixed the Remote Control diff listing a file twice when the branch renamed it and it was then edited
* \[VSCode] Fixed being signed out of Claude Code in every window and terminal when the sign-in server took 10 to 30 seconds to answer the extension's token refresh
* \[VSCode] Fixed keys pressed while an input method (IME) is composing moving focus on or declining a permission prompt, running menu rows and closing dialogs (anthropics/claude-code#106358)
* \[VSCode] Fixed the permission prompt for Bash, Edit, Write and other built-in tools not showing why a safety check asks
* \[VSCode] Fixed a half-written plan comment being lost or moved to another passage, and an input method's Enter sending the comment, ending a session rename or picking an @-mentioned file
* \[VSCode] Fixed the limit banner not saying when usage credits are in use, and the session survey covering that banner and the usage credits card
* \[VSCode] Fixed screen readers not announcing a permission request that arrived while the Account & Usage dialog was open until that dialog was closed
* \[VSCode] Fixed a proposed-edit diff tab staying open, with an Accept button that did nothing, after its terminal Claude Code session disconnected
* \[VSCode] Fixed short tool inputs and outputs cut off at the panel's edge with no way to read the rest (they now open in an editor tab), and dragging to select text also opening one
* \[VSCode] Fixed the Up key putting an earlier message over text that an input method (IME) is composing in the message box (anthropics/claude-code#101294)
* \[VSCode] Fixed dropping an Explorer folder onto the chat inserting nothing on VS Code 1.103 to 1.139 or in a floating chat window, and the drop highlight vanishing with a false "Hold Shift" hint
* \[VSCode] Fixed a permission prompt moving keyboard focus away from the details you were scrolling as its buttons switched on
* \[VSCode] Fixed file links in a Claude tab opening in another editor group when `claudeCode.lockEditorGroups` is off (anthropics/claude-code#108884)
* \[VSCode] Fixed ranges written with a single tilde (`3~5 … 7~10`) losing their tildes and showing struck-through text between them; only `~~text~~` is struck through now
* \[VSCode] Fixed dictation errors wrapping into a narrow column, the spinner turning while a question card waits, and a NUL symbol after each letter in the output of a failed UTF-16 command

**2.1.328**

November 19, 2026

**Added**

* Added auto mode for Claude Opus 4.6 and Sonnet 4.6 on Amazon Bedrock, Google Cloud's Agent Platform, Microsoft Foundry and Claude apps gateway; interactive sessions with no permission mode start in it
* Added `"onFailure": "block"` for `mcp_tool` hooks, as for command and HTTP hooks: a hook whose call fails blocks the action
* Added a warning when a message from a session that skips permission prompts may be held and dropped by a cloud session
* Added a notice in `/status` and `claude doctor` when an OpenTelemetry exporter has no endpoint and its data would likely be lost
* Added `CLAUDE_CODE_DISABLE_DEFERRED_TOOL_RESUME`, which lets a host stop `claude -p --resume` and `--continue` from running a tool call that a hook deferred
* Added support for apps that embed Claude Code to switch on the policy plugin's `allowManagedModsOnly` option; an admin's managed settings still win
* Added a startup warning to the Claude apps gateway when a policy's `maxEffortLevel` is not a valid effort level
* Self-hosted runner: Added `--repository-folder` to name the folder that sessions use for a repository at `--capacity 1`, in place of its path under the base folder, which can't be a symbolic link
* Self-hosted runner: Added a start-up warning when the host's settings.json sets a default permission mode that sessions ignore
* Self-hosted runner: Added `--hook-label` to `claude self-hosted-runner orchestrator`, to hand chosen session labels to the `spawn-runner` hook
* Self-hosted runner: Added `--metadata key=value` to `claude --environment`, to label a session for the `spawn-runner` hook
* Self-hosted runner: Added `claude_code_self_hosted_orchestrator_session_queue_wait_by_reason_seconds` to the orchestrator's `/metrics`, so a re-opened session's wait can be told from a new one's
* Self-hosted runner: Added an orchestrator metric, `claude_code_self_hosted_orchestrator_sessions_given_up_total`, that counts by cause how often Anthropic gave up starting a runner for a session
* \[VSCode] Added a notice when a message from another session is held, with a link to the settings file that can allow it

**Changed**

* Changed plan mode and Bash prompts for Opus 4.6 and Sonnet 4.6 on third-party providers to use and offer auto mode, as on newer models; `disableAutoMode` turns both off
* Changed Code Mode to no longer run UserPromptSubmit hooks, managed ones included, on scripts' output; to redact that output, use a PostToolUse hook with `updatedToolOutput`
* Changed `/code-review` on most models to report only bugs and CLAUDE.md violations; run `/simplify` for reuse, simplification and efficiency cleanups
* Changed `/code-review` to mark each finding Important, Pre-existing or Nit on most models, and to end each summary with a suggested fix; a clean review's list now reads "Code review found no issues."
* Changed `deniedMcpServers` entries of the form `claude.ai <name>` to apply to that connector in cloud and self-hosted runner sessions too
* Changed managed `PostToolUse` hooks to no longer fire for calls refused before they ran: no log entry, rewrite, block or stop there; `PostToolBatch` gets most, not marked as refused
* Changed `/bug` to ask Yes or No before sending, so repeated Enters no longer send a report or open GitHub
* Changed subagents in `claude -p`, the Agent SDK, desktop and VS Code to wait for their own subagents by default when `CLAUDE_CODE_FORK_SUBAGENT=0` is set
* Changed `claude -p` with `CLAUDE_CODE_FORK_SUBAGENT=0` to count a background subagent and those it waits for against one 10-minute wait; raise `CLAUDE_CODE_PRINT_BG_WAIT_CEILING_MS` for longer chains
* Changed a shell command rewritten by a PermissionRequest hook to a sandbox-excluded command to run outside the sandbox
* Changed the Claude in Chrome welcome screen and `/chrome` to say that Claude Code asks before Claude acts on a site, unless your permission mode or a rule in `/permissions` answers
* Changed Claude Desktop and Agent SDK sessions on third-party providers or with telemetry or feature flags off to end the turn when closed with a question open, instead of continuing without an answer
* Changed pasted text to be marked for Claude as pasted, on third-party providers or with telemetry or feature flags turned off
* Changed subagent progress summaries in terminal sessions on the Anthropic API to be written by the default small fast model from short notes, also with telemetry off, using far fewer tokens
* Changed how a sandbox that can't start is reported, unless `sandbox.failIfUnavailable` is set: the next sandboxed Bash command is refused and says that the sandbox is off for the session
* Changed `/list-agents` to show its list to you alone; Claude lists sessions itself when needed
* Self-hosted runner: Changed the built-in `gh api` to be off by default where settings guard Claude's GitHub tools by name; `--use-anthropic-gh true` turns it on
* Self-hosted runner: Changed a `claude` that a wrapper script runs before the session's own `claude` is up, or after it has ended, to have no Anthropic-managed git
* Self-hosted runner: Changed `CLAUDE_RUNNER_SESSION_UUID` and `CLAUDE_CODE_REMOTE_SESSION_UUID` to both be set for the session and its `checkout`, `post-session` and `spawn-runner` hooks
* Changed self-hosted runners at `--capacity 1` to refuse a session earlier when the path of a repository it pushes to is a symbolic link

**19 improvements**

* Improved `claude -p` and SDK sessions to fetch managed-settings plugins that have their own git repository, in the background, for a later session
* Improved how soon managed-settings plugins from a git marketplace load on a fresh machine in `claude -p`, SDK and Claude Desktop sessions; a short run may exit up to 30 seconds later
* Improved the time to resume large sessions
* Improved memory use when resuming a session with many images
* Improved memory use and response time in long SDK and desktop sessions that run slow commands or tools
* Improved Code Mode's speed in auto and bypass-permissions modes by removing a 0.75 second pause after most scripts
* Improved prompt caching for new Code Mode sessions that have MCP servers, and Claude is now told when a server is still connecting and when the list of servers changes
* Improved Code Mode's token use with shorter tool descriptions
* Improved Code Mode to show the command a script is running, and its output, while it runs
* Improved Code Mode edits: an edit that changes nothing no longer stops a script, and Claude is told where a failed edit matches or comes closest
* Improved Code Mode: Claude is now told which tool calls were still running when a script failed
* Improved how Claude starts dev servers in Code Mode's auto and bypass modes: Claude is told to run them as background tasks that show in `/tasks`
* Windows: Improved Code Mode by telling Claude that scripts' shell commands run in Git Bash and that PowerShell aliases run instead of functions with the same name
* Improved starting several in-process teammates at once: far fewer now fail with "Lock file is already being held"
* Improved the computer use approval dialog: it now shows each app's level of access and plainer warnings
* Improved cross-session messaging: Claude now explains that Remote Control is off when a cloud session or another computer is not listed
* Improved `claude -p` text output to say on stderr when a message from another session is held or dropped, and how to allow it
* Improved Claude's answers on who can open an artifact it published: Claude is now told to check the artifact again instead of repeating the last publish's answer
* Improved resumed self-hosted runner sessions: Claude now checks whether its earlier work is still there, and says what is missing

**91 bug fixes**

* Fixed Bash commands in zsh stopping with a "not found" error at a word that starts with `=`, such as `echo ====` or `[ a == b ]`; `=cmd` no longer expands to a command's path
* Fixed automatic compaction reusing the session's earlier system prompt instead of rebuilding it the way `/compact` does
* Fixed markdown rendering freezing on some very long or malformed input
* Fixed rare screen freezes
* Fixed Esc often being lost at a permission prompt or question when you typed straight after it; in terminals that send Alt as Esc and a key, an unused Alt or Option key now declines there
* Fixed a paste or a terminal's reply being typed into the prompt when a slow connection cut it in two
* Fixed saving a scheduled task erasing the project's other saved tasks when the scheduled tasks file can't be read, on third-party providers or with telemetry or feature flags turned off
* Fixed a scheduled task with a typo in the project's scheduled tasks file being deleted the next time that file was saved
* Fixed a case where a resumed cloud session could lose its compaction summary or recent messages when a message was saved late
* Fixed the token counts on the spinner and for subagents counting a retried reply twice, missing replies that were not streamed, and standing still while Claude thinks
* Fixed the error shown when usage credits run out mid-response, which named a rate limit
* Fixed auto mode failing every turn outside Claude Desktop with `CLAUDE_CODE_DISABLE_EXPERIMENTAL_BETAS` set behind a gateway rejecting betas, on Bedrock, Agent Platform, Foundry or Claude apps gateway
* Fixed `CLAUDE_STREAM_IDLE_TIMEOUT_MS` not lengthening the 5-minute connection limit on gateways, custom base URLs and cloud providers
* Fixed some Claude Desktop sessions on third-party providers, other than scheduled tasks, ending for good with "Prompt is too long" after large tool results; the largest are now left out
* Fixed MCP tools whose input schema starts with `anyOf`, `oneOf` or `allOf` going missing on third-party providers or with telemetry or feature flags turned off
* Fixed an MCP tool with an invalid input schema failing requests on third-party providers or with telemetry or feature flags turned off; the tool is now left out and Claude is told why
* Fixed effort being turned off for a subagent's model for the session if Bedrock, Google Cloud's Agent Platform or Foundry refused its progress summary's effort setting (regression in 2.1.327)
* Fixed Code Mode stopping a script when a permission prompt outside auto or bypass mode, a plan approval or a question stayed open for ten minutes
* Fixed Code Mode scripts in auto and bypass-permissions modes failing to call an MCP server that had connected while the previous script was running
* Fixed Code Mode scripts not running in the background in auto or bypass permissions mode in a session chosen in the `claude --resume` picker
* Fixed Code Mode losing a loaded skill, hook context or a note typed with a permission approval when resuming a session in which one reply ran several scripts
* Fixed Claude not being told that a Code Mode script was cut off when the session was resumed from the picker or in a mode that asks for permission
* Fixed Code Mode silently using `undefined` for top-level variables that an earlier failed script never set
* Fixed Code Mode scripts not being told when a failing command's long output was cut
* Fixed Code Mode refusing valid scripts that start with a `{` block
* Fixed Code Mode refusing scripts that use both a top-level `await` and a top-level `return`
* Fixed an @-mentioned small file not being attached in Code Mode after a script had read or written it
* Fixed Code Mode offering `write()` and `edit()` to read-only subagents that can't call them
* Fixed Claude starting a turn by itself in Code Mode when Esc was followed by a command such as `/model`
* Fixed Claude in Code Mode not being told to run workflows only when you ask, or the workflow size you set in `/config`
* Fixed Remote Control repeating the same disconnect message, and telling you to retry a session that can't reconnect
* Fixed a waiting permission prompt being lost, and its answer ignored, when a remote session restarted while the service was slow
* Fixed cloud sessions resuming a cleared conversation after a rewind followed by `/clear`
* Fixed a remote session losing a turn's tool calls and results when its runner or worker was lost after a dropped model stream had been retried
* Fixed cloud and Remote Control sessions that just started, or have an @ in their title, being unreachable in cross-session messaging from a session with Remote Control on
* Fixed Claude being told that cloud sessions can never reply; it now learns when a reply can come and how else to get the result
* Fixed `/diff`, the Changes pane of Remote Control sessions and the diff beside an edit leaving out committed work after a command moved into another repository
* Fixed Remote Control not showing a running workflow's agents when a session run by an IDE extension or other SDK app is opened over an hour after the workflow last made progress
* Remote Control: Fixed an idle Desktop or VS Code session showing as running after Remote Control is turned on
* Fixed the model saying background agents were still running after an SDK interrupt had stopped them
* Fixed Send now in the desktop app and SDK hosts telling Claude that a stopped web search found no results
* Fixed Cmd+letter being typed into the prompt in terminals that report Cmd
* Fixed Ctrl+click opening a link twice in GNOME Terminal, side mouse buttons acting as clicks, and the first wheel notch in the other direction being ignored after a pause, in fullscreen mode
* Fixed Shift+Enter in Konsole outside tmux and ssh, and Alt shortcuts on non-Latin keyboard layouts in terminals that speak the kitty keyboard protocol
* Linux: Fixed pasting in other apps freezing while Claude Code is suspended with Ctrl+Z, when `xclip` or `wl-copy` is installed
* Linux: Fixed Ctrl+V missing the clipboard image, pasting an old one or hanging
* Fixed text copied in fullscreen mode including the quote bar, losing spaces at line wraps when a drag scrolled upward, or missing words under the "Jump to bottom" pill
* Fixed an image path pasted into a `!` command becoming an attachment
* Fixed Ctrl+C showing no exit warning while the `?` shortcuts list is open
* Fixed Ctrl+R search in fullscreen mode and the `/theme` color editor picking the wrong row when keys arrive together, and keys being dropped there and in the search of `/config` and `/plugin`
* Fixed wrong or missing colors inside GNU screen
* Fixed many background notifications cutting into the top border of open dialogs in fullscreen mode
* Fixed a message to a background agent showing a long file path in place of a pasted image
* Fixed `/goal` removing a skill's Stop hook, or ending early on another hook's result, when both had the same wording
* Fixed `/bug` saying cancelled after the report was sent
* Fixed Esc not dismissing the transcript share question for Pro and Max users
* Fixed `/hooks` losing your place when going back
* Fixed `/export` writing a file named `.txt` when the name was left empty
* Fixed `/terminal-setup` in Zed replacing a symlinked `keymap.json` with a plain file
* Fixed `/install-github-app` adding a code review workflow when asked to update the existing workflow file
* Fixed `/plugin` reopening a skill, or closing the open page, when a slow save or removal finished after you went back
* Fixed `/plugin` asking to uninstall the wrong plugin, or ignoring Esc, after leaving a plugin while a change was still running
* Fixed typing and arrow keys not working on the `/plugin` Installed tab after a search with no results or a click on the tab row
* Fixed holding Enter in `/plugin` turning off several installed plugins
* Fixed the `/usage` plugin total stopping at 2,000 tokens on 1M context models, and low token estimates in `/usage` and `/plugin` when no model is picked
* Fixed Esc on the Bedrock access keys step closing `/login` instead of going back
* Fixed `/exit` and Ctrl+D describing running work differently, and `/exit` warning about a workflow that had stopped
* Fixed Claude calling an artifact private after reading one in a shared folder or publishing to another organization's, and saying only named people can open one when its folder's people can too
* Fixed a plugin's toast sometimes showing another plugin's text
* Fixed a mod saved just after a turn began sometimes reloading mid-turn instead of at the turn's end
* Fixed one malformed `OTEL_RESOURCE_ATTRIBUTES` entry dropping the variable's other labels from metric points, events, and spans. Now only that entry is left off
* Fixed agent hooks running past their timeout while compacting after a request was refused as too large
* Fixed a crash at startup when `FORCE_COLOR` is set to a negative number
* Fixed a crash in secret masking when the machine is almost out of memory
* Fixed the Bash sandbox on Linux renaming `.git/HEAD` after each command when the branch name is not valid UTF-8
* Self-hosted runner: Fixed all running sessions being stopped when a proxy or web filter answered a poll with HTTP 200 and a body such as `{}`; the runner now retries such a poll
* Self-hosted runner: Fixed deletion of a kept clone's objects or refs, and of commits that existed only there, after a temporary disk error; that start now fails instead
* Fixed self-hosted runners stopping when their token ran out on a host whose clock is slow or was set back
* Self-hosted runner: Fixed sessions with Anthropic-managed git losing git access to GitHub after a script or hook in the session ran `claude` again
* Fixed self-hosted runners with Anthropic-managed git being unable to fetch or push where the machine's git config sets `http.proactiveAuth`
* Self-hosted runner: Fixed a runner that exited without telling the server when setup failed after it had registered; it now deregisters with a reason, and an on-demand runner reports the failed start
* Self-hosted runner: Fixed archiving or requeueing a session not taking effect while it waited for another session to prepare the same repository (`--capacity` above 1)
* Self-hosted runner: Fixed a session with a damaged `.claude.json` failing every later start under `--trust-workspace false`; it now starts on defaults, with MCP servers turned off there on again
* Self-hosted runner: Fixed a failed start's message losing the words that say what failed when a checkout hook or git printed a lot
* Fixed the self-hosted runner skipping its post-session hook when a disk stalled for a few seconds; on a dead disk a session's end can take 25 seconds longer by default
* Fixed self-hosted runners: a session that resumes in a new Claude config directory no longer loses its task list
* Fixed Claude not being told when a self-hosted session starts without one of its repositories, and why
* Self-hosted runner: Fixed `--correlation-id` of `claude --environment` not reaching the `spawn-runner` hook
* Fixed the self-hosted runner setup wizard's key rotation advice, which now warns that revoking a key stops the sessions running under it
* \[VSCode] Fixed the permission prompt cutting off its No button, reply field or title when the panel is low or a command, URL or description is long
* \[VSCode] Fixed failed or blocked tool calls showing no reason or a reason cut short, and Glob and Grep counting an error as results

**2.1.327**

November 17, 2026

**Added**

* Added a confirmation before `/install-github-app` changes a repository
* Added `claude mcp add-json <name> -` to read the server's JSON from stdin, so tokens can stay off the command line; not available inside a Claude Code session
* Added a line when a resumed session's earlier messages can't be loaded
* Added a list in `/status` of broken agent, skill, command and output style files, keybinding errors, an unavailable sandbox, ignored permission settings and hook matchers that never match
* Added a note in `/config` when other settings override a row
* Added `x-claude-code-managed-settings-checksum` to the gateway hint headers; sent where managed settings set `CLAUDE_CODE_GATEWAY_HINT_HEADERS=1`, including where they already do
* Added support for naming a session's billing group with the `attributionProject` setting, for Claude apps gateways that set `admin.billing_group_tag`
* Added `/tui classic` as the name for the non-fullscreen renderer; `/tui default` still works
* \[VSCode] Added "Claude Code: Add to Chat" to the Explorer's right-click menu, which @-mentions the selected files and folders in the chat

**Changed**

* Changed some pre-started background sessions to be discarded after an account change
* Changed a workflow paused at a usage limit in the terminal to stay paused after a login, until the earlier login returns or you type a prompt
* Bug fixes and reliability improvements
* Changed `ExitWorktree` to ask before removing a worktree that may hold unsaved work; refused in don't-ask mode or with nobody to answer, unless an allow rule, auto or bypass permissions mode allows it
* Changed `claude mcp add --scope project` to stop, instead of overwriting the file, when `.mcp.json` lists its servers at the top level with no `mcpServers` key
* Changed the arrow keys on most permission prompts to stop at No instead of wrapping around; a number past the last answer moves to No
* Changed path checks to refuse some symbolic links
* Changed what counts as inside a working directory, so some paths now ask for permission
* Changed `permissions.blockReadsOutsideWorkingDirectories` to ask about more Bash commands in bypass and auto modes, and to deny some in auto mode
* Changed `permissions.blockReadsOutsideWorkingDirectories` to refuse more Bash commands that name a path under a Read or Edit deny rule, where it used to ask
* Changed auto mode's notice about falling back to billed classifier requests to say that an upcoming release removes the fallback; each action it would have checked will be asked about or denied
* Changed auto mode to ignore more allow rules that run any package, like `Bash(pnpm dlx *)`, and path or version forms of ones it already ignored (`/usr/bin/npm run:*`); the safety check decides those
* Changed `/sandbox` and most `/config` value lists to be unnumbered outside screen reader mode; use the arrow keys and Enter
* Changed Bash commands whose variables expand to very long text to be denied, with a message that says to use shorter values or a file
* Changed the PowerShell tool to ask before one more command, even under a rule naming it; if nothing answers, it's refused unless a whole-tool rule, auto mode or bypass permissions mode allows it
* Changed a subagent resumed by a sibling's message to follow the session's permission settings; it may now ask, or be refused where nobody can answer
* Changed `--worktree` with a relative `--add-dir` beside the launch folder to give the Bash sandbox that folder, not one beside the worktree
* Changed some `--worktree` starts with a relative `--add-dir` above the launch folder, such as `..`, to give the Bash sandbox, and a `--bg` session, only the worktree
* Changed Claude in Chrome to refuse uploading some credential files; attach those to the page yourself
* Changed artifact approval in organizations that require it for each new artifact: an artifact that only a plugin created or allowed can be refused
* Changed sessions with nobody to ask to refuse a new artifact at once, with no permission prompt, in organizations that require approval of each one
* Changed the Artifact tool to refuse calls once settings turn Artifacts off, in sessions already running too
* Changed the Artifact publish prompt to stop offering "don't ask again" in subagents and after a background task result, someone else's message or a compaction
* Changed `claude plugin eval` to keep its deny rules over a plugin's permission hook, and to flag calls the hook let through
* Changed MCP server logs to record the mode, action, and field names of elicitation requests and hook answers, not their full contents
* Changed most prompts to ignore answers other than Esc for a moment after resuming with `fg`
* Changed Code Mode to no longer refuse to start when an installed mod hooks tool calls; an administrator can still keep Code Mode off in managed settings
* Changed subagents launched without a model to stay on the model they started on when resumed, including after `/model`
* Changed the first subagent on a model to wait up to 1.5 seconds (10 in `claude -p`) for that model's settings from Anthropic, instead of starting without them
* Changed restarted background subagents, and turns that start by themselves, to wait for plugins to load
* Changed prompt history to leave out most launch prompts of sessions that another Claude Code session started, such as `claude --bg` run by Claude
* Changed subagent progress summaries in terminal sessions on Amazon Bedrock, Google Vertex AI and Microsoft Foundry to be written from short notes, not the whole conversation, using far fewer tokens
* Changed non-interactive (`-p`) mode to run fewer git commands before the first request
* Changed first-run setup to skip terminal setup in remote VS Code, Cursor and Devin Desktop sessions, where it cannot change settings
* Changed fullscreen text selection to leave out the glyph of system, thinking and inbound message lines
* Changed Anthropic-hosted cloud sessions to ignore more of a repository's flag and plugin delivery settings; its `CLAUDE_CODE_DISABLE_NONESSENTIAL_TRAFFIC` now acts at most as `DISABLE_TELEMETRY`
* \[VSCode] Changed a chat edit's diff to stay open and keep asking for approval when a terminal session in the same window sends a prompt
* \[VSCode] Removed unused tools from the IDE connection (openFile, saveDocument, getOpenEditors and related)

**26 improvements**

* Improved the speed of a session's first Bash command: shell start-up files may now run before it's approved, even if it's refused; set `CLAUDE_CODE_DISABLE_SHELL_HEAD_START=1` to turn this off
* Improved commits on newer models and in PowerShell: Claude is now told not to commit files that likely contain secrets
* Improved sandboxed shell commands: Claude now sees when a command exempt from the sandbox stayed in it because its permission check relied on the sandbox
* Improved the refusal for shell commands with no `rm` that the dangerous `rm` check can't parse, so Claude can resend harmless ones in plain syntax instead of giving up
* Improved resuming very long sessions: a transcript read that ends early is now retried once, so messages are lost less often
* Improved subagent answers that hit the output token limit twice: they now more often come back whole or say up front that they are partial
* Improved long replies on unrecognized models: a reply cut at 32,000 output tokens now continues with a limit of 128,000
* Improved the reminder about a completed subagent after compaction: if Claude can't read the agent's output file, it is now told to ask the agent with `SendMessage`
* Improved the warning shown when an API key and an Anthropic profile are both set: it now says which one is in use and how to switch to the profile
* Improved `/plugin`: the question before removing a marketplace now says that its plugins' settings and saved data are deleted, and a marketplace's page no longer shows another marketplace's error
* Windows: Improved start-up time with no Git Bash and no `pwsh` on PATH by checking PowerShell's standard install locations at once; System32's `powershell.exe` now wins over one earlier on PATH
* Improved startup time on Windows when PATH points to Git for Windows' bin folder, by starting git.exe directly instead of through its launcher
* Windows: Improved PowerShell tool speed by up to about half a second per command
* Improved how soon the Bash tool's diff of changed files is ready in auto and bypass permissions modes
* Improved speed of the Bash permission check on very deeply nested missing paths on macOS and Linux, and of secret masking on very long text with a URL
* Improved transcript search to find text in edits and written files
* Improved speed of reading large PNG images, and the quality of the JPEG sent in their place
* Improved the Artifact tool to read an uploaded file by the address the artifact's page shows; other forms still fail, most with a message that says to read uploads one per call, by id
* Improved the Artifact tool to ignore `prompt`, `limit` and `label` on some calls that do not use them instead of failing the call
* Improved MCP server pages in `/mcp`: local, remote and agent servers share one layout, menus end in Back, and actions are no longer numbered outside screen reader mode; use the arrow keys and Enter
* Improved narrow terminals: `/status`, forms and detail screens lay out better, `/model` and `/effort` fit at about 40 columns, and key hints such as `←/→ to adjust` stay
* Improved `/install-github-app`: the repository, secret and API key steps use the standard list and keys, with shorter messages, a spinner and clearer errors
* Improved `/desktop`: the download question is a standard list instead of y/n
* \[VSCode] Improved speed when Claude makes several edits in a row: queued edits share one wait for new problems; a problem may be reported with a later edit
* \[VSCode] Improved @-mention file search speed in large workspaces when `rg` is on your `PATH`; results now rank much as in the terminal, with less tolerance for typos
* \[VSCode] Improved startup: the model picker is ready at once in folders opened for the first time, empty windows and worktrees, except on third-party providers

**100 bug fixes**

* Remote Control: Fixed stopping the server in worktree mode deleting a running session's git-ignored files, such as `.env`
* Fixed self-hosted runners with `--use-anthropic-git-proxy` deleting a non-empty directory named by `GIT_CONFIG_GLOBAL` at startup: the runner now keeps it, ignores the variable and warns
* Fixed `claude mcp add` and `claude mcp remove` with project scope deleting other top-level keys from `.mcp.json`, such as `$schema` or another tool's `servers`
* Fixed `/export` overwriting an existing file without asking: the dialog now asks, and `/export <name>` keeps the file and says to run `/export`
* Fixed a command you had allowed still running after you pressed Stop, when the approval arrived after a restart, in cloud and self-hosted runner sessions with no feature flags loaded
* Fixed Enter closing `/teleport`'s load error screen
* Fixed a click followed by Enter in `/plugin` installing or disabling a plugin
* Fixed a half-typed `!` command running on an extra Enter after the usage limit menu
* Fixed some `--disallowedTools` rules with parentheses in their content
* Fixed auto mode ignoring some wildcard PowerShell allow rules that name a script with `.\`, such as `PowerShell(.\scripts\build.ps1 *)`
* Fixed a running Code Mode script in auto mode getting permission prompts and denials once Claude started a second script that auto mode also allowed
* Fixed a nested `claude` with its own token being refused by `forceLoginOrgUUID`: commands that don't get the session's token no longer get its `CLAUDE_CODE_OAUTH_SCOPES`; set it on any that need it
* Fixed headless sessions losing stored messages on resume when a message was sent again with the same UUID after the process was killed
* Fixed cases where a session resumed after an empty reply or a killed command lost an answer, or brought back a rewound prompt, after another crash or a move to the background
* Fixed a remote session forgetting messages sent after Stop was pressed during a restart, if Claude Code then crashed
* Fixed tasks created after `/clear` being lost, and cleared tasks coming back, when a cloud or self-hosted runner session with no feature flags loaded resumed later
* Fixed a compaction right after a reply cut at the output token limit losing that reply's tool call and its result
* Fixed a settings change from `/config` and similar commands failing to save with no warning; a line under the prompt now says so
* Fixed `/rewind` closing without a word when some files could not be restored
* Fixed pasted images being dropped when the prompt starts with a file path such as `/tmp/a.txt`
* Fixed agents passed with `--agents` being lost once plugins loaded or reloaded
* Fixed a plugin's agent being dropped when resuming a session from the `--resume` picker
* Fixed Claude Code refusing to start when `https_proxy` or `HTTPS_PROXY` is a bare `host:port` and neither its input nor its output is a terminal (the desktop app, an SDK, cron)
* Fixed Claude Code on Linux sometimes returning to the shell while restarting itself at startup, such as after the first sign-in to a Claude apps gateway or when turning on Code Mode
* Fixed `claude -p` hanging before its first request when the fetch of a model's settings stalled, such as at a proxy; it now goes on without them after 10 seconds
* Fixed the screen staying blank or frozen after a brief out-of-memory error
* Fixed a rare display fault that could freeze the screen or end the session
* Fixed cloud sessions breaking when a program left thousands of connections open to the session's network proxy
* Fixed a turn hanging when a mod's `$.model.complete` or `$.model.classify` call met a usage limit: the call now gets the API's error at once; mods should handle that error
* Fixed stalls on a compaction reply with thousands of unclosed tags and on some very long WebFetch URLs; WebFetch now refuses a URL over 2,000 characters before any permission prompt
* Fixed a message with thousands of `@` mentions stalling before Claude replies; only the first 100 mentions are now looked up as files
* Fixed the prompt freezing after rejecting a write to a very large file; a rejected write now shows a short preview
* Fixed a crash when a burst of keys reached the search box in `/plugin`
* Fixed a false crash report and exit code when a suspended session resumes, or at exit, where a Linux security policy blocks a process from signalling itself
* Fixed remote MCP servers staying disconnected after a longer outage such as a VPN drop: most servers on other machines reached by hostname over https are now retried in the background for about a day
* Fixed Edit refusing with "File has not been read yet" after a compaction on unchanged files outside the project that Claude had already read in full
* Fixed Grep repeating or skipping results when paging with `head_limit` and `offset`; content and count results are now sorted by file path
* Fixed Read failing on Jupyter notebooks that contain an output of an unknown type
* Fixed NotebookEdit removing the notebook file's final newline
* Fixed the Read tool reporting 512KB instead of the real size when a file of 10 MB or more is too large to read at once
* Fixed the Bash tool's diff of changed files not naming files that are binary, too large or too many to show
* Fixed artifact publishes failing with "the source file changed between approval and publish" when a synced or remote-backed folder had only changed the file's timestamp
* Fixed a new artifact that you approved being refused in a cloud scheduled task's session, in organizations that require approval of each new artifact
* Fixed a new artifact being refused after an app built on the Agent SDK approved it, in organizations that require approval of each new artifact
* Fixed `/artifacts` showing part of your list, or "No artifacts yet", when a request for more of the list failed: it now tries again, then warns if it can't load the whole list
* Fixed in-process agent teammates on a different model from the lead compacting at the lead's context limit and on the wrong model; they now use their own limit and model, at that model's rate
* Fixed a finished subagent resuming on the model and effort of a sibling subagent that messaged it
* Fixed the main conversation not being told a background agent had finished when the subagent that started it ended by itself without reading the result, outside auto mode
* Fixed Claude reporting a background agent as still running when it had waited 30 seconds or more on a permission prompt in the desktop app, on the web and in the SDK
* Fixed Claude not being told in auto mode when a background agent's reply to a follow-up message was dropped, and reduced repeat wake-ups there from agents waiting on background commands
* Fixed the desktop app, Claude Code on the web and VS Code showing a raw task notification as a subagent's prompt after its background task woke it
* Fixed messages sent from another session with "later" priority joining the running turn, instead of waiting for it to end, in Remote Control and Claude Desktop sessions
* Fixed messages to cloud and Remote Control sessions being reported as failed with a stale address after a timeout or rate limit; Claude now says when a message may have arrived
* Fixed cloud sessions giving no error when a `UserPromptSubmit` hook blocks a message sent while Claude works
* Fixed failing hooks showing nothing: SubagentStop in background agents, SessionEnd at `/clear` and `/resume`, and CwdChanged and FileChanged in fullscreen
* Fixed a Stop hook that failed to run being shown as having reported a problem
* Fixed focus view keeping a finished reply hidden while a Stop hook was running
* Fixed Claude getting a long managed PostToolUse hook output twice when a mod added context to the tool call
* Fixed `/model` listing the wrong models in some terminal sessions when a project's `.claude/settings.json` sets `ANTHROPIC_BASE_URL` to an LLM gateway
* Fixed `/statusline` writing to `~/.claude/settings.json` when `CLAUDE_CONFIG_DIR` points to another folder
* Fixed `claudeMdExcludes` patterns on Windows not matching a path whose drive letter is written in the other case
* Fixed `claude agents` and `claude rm` refusing to remove a fully pushed session ("The worktree has unpushed commits") when its worktree has a file or folder named `HEAD` at the top level
* Fixed long ListAgents results hiding most sessions on accounts with many cloud or Remote Control sessions: long lists now come in pages
* Fixed slow turns in resumed sessions for organizations with tens of thousands of connector tool permissions
* Self-hosted runner: Fixed `claude -p` started by a session's script or hook waiting out rate limits, because it inherited the session's own retry setting
* Fixed the spend limit menu reporting a changed limit when the server refused it
* Fixed a second `x` on a task's details in `/tasks` stopping the next task too
* Fixed Esc being ignored on a permission prompt that had just appeared
* Fixed lists that load their rows late sometimes ignoring Enter and the arrow keys
* Fixed `/autofix-pr` holding the keyboard after Esc while it stopped the cloud session; the dialog now closes at once, and a stop that fails is reported afterwards with a link
* Fixed a blank screen and stray mouse codes in the shell after quitting with ctrl+c just after ← opens the agents view
* Fixed Ctrl+C right after the trust question leaving the terminal in fullscreen
* Fixed the shell flashing on screen when ← opens the agents view in fullscreen mode
* Fixed terminal display faults: most scrambled scrollback in Ghostty on resize, link addresses hidden in Windows Terminal under old tmux and in VTE 0.50.0, and no selection highlight with 16 colors
* Fixed some garbled rows in tmux with `allow-passthrough` on inside kitty, Ghostty or iTerm2
* Fixed `/mcp` saying no servers were configured after one was added during a session or declined; it now says what to do
* Fixed `/hooks` leaving out hooks given by `--settings`
* Fixed the `/` menu listing a row for each skill of the same name, though every row ran the first
* Fixed `/teleport` showing no message when the chosen session failed to resume
* Fixed n and N in transcript search skipping matches
* Fixed cancelling a transcript search (ctrl+o, then /) in a long session landing far from where the search started
* Fixed up and down losing the cursor's column over a short or blank line
* Fixed Tab in shell mode filling in a file name after `&&`, `;` or `|`, where a command goes
* Fixed the selected session leaving the screen in `claude --resume` and `/resume` when branch names or folder paths are long
* Fixed the MCP tool list in `/mcp` and `/plugin` losing your place when going back from a tool
* Fixed `/resume` listing one session fewer than the window has room for, and a 'Resend your message' hint after most spend caps, where resending can't help
* Fixed an MCP server's long question being cut off after one row, text fields hiding long pastes with no sign, and a doubled divider line in `/plugin`'s options and `/login`'s Bedrock and Vertex steps
* Fixed the "+N lines" count being too high for command output with links or colors, and the transcript's `?` help hiding how to exit in a short window
* Fixed Ctrl+C twice not closing `/chrome` from its browser list
* Fixed a number and Enter typed too early at an agent's plan approval in screen reader mode causing the next number to be dropped too
* Fixed Claude trying to read design system token files that do not exist when starting a deck or design
* Fixed exit not saying that a worktree was kept
* Fixed `/hooks` help naming input fields that do not exist
* Fixed question dialogs naming ctrl+g after the external editor key was rebound
* Fixed two sign-in error messages that pointed to the Claude subscription option on computers where `forceLoginMethod` is set to `console`
* Fixed `/config` saying the dialog was dismissed instead of "Set theme to …" after changing the theme
* \[VSCode] Fixed the permission prompt not showing the reason that a PreToolUse hook gives when it asks for confirmation (anthropics/claude-code#85950)
* \[VSCode] Fixed long tool and file names being cut off in a permission prompt's title
* \[VSCode] Fixed a terminal session's diff showing the previous proposed edit after you typed in it and Claude edited the same file again
* \[VSCode] Fixed Escape also stopping Claude's response when it closes the feedback or "Build a custom style" dialog, the @-mention menu, the model, mode or "+" menu, or another popup

**2.1.326**

November 16, 2026

**Added**

* Added support for turning on Code Mode while agent teams are enabled; if you already turned it on, sessions with teams on now start in Code Mode
* Added a startup warning when an `--allowedTools`, `--disallowedTools` or `--tools` value has an entry that doesn't look like a complete rule
* Added a message explaining why MCP servers stop loading when an administrator adds `managed-mcp.json` during a session
* Added a row to `/status` that says when your provider or an environment variable such as `DISABLE_TELEMETRY` turns features off
* Added a note in `/plugin` and `claude plugin list` when a malformed `plugin.json` field such as `author` or `homepage` is ignored
* Added Ctrl+O to show hidden startup notices
* Added a hint in the empty prompt that says what to do after a request fails
* Added an `esc to stop` footer hint in a subagent's view where Esc would stop it
* Added `OTEL_RESOURCE_INCLUDE_HOST` to include `host.name` and `host.id` in OpenTelemetry resource attributes (off by default)
* Added `overflowX="scroll"` on a mod's `Box`, and `maxLines` and `wrap="clip"` on its `Text`
* \[VSCode] Added a `claudeCode.promptSuggestions` setting that turns prompt suggestions off

**Changed**

* Changed edits in a session's mods folder to ask more often, and sandboxed commands to write to fewer folders; if every edit asks, remove any link there to an unreadable or network path
* Changed terminal and VS Code sessions in organizations with the Claude Code + Cowork HIPAA configuration to start in auto mode by default; `disableAutoMode` turns it off
* Changed terminal and VS Code sessions with no mode set to start in auto mode, not Manual mode, when your organization's policy hasn't loaded
* Changed a `managed-mcp.json` added mid-session so it may apply at the next check; restart open sessions for it to apply in full
* Changed Code Mode's `$` shell helper to refuse some values with an error; nothing runs
* Changed auto mode to stop some shell commands that ran before
* Changed some Bash commands on macOS that ran before to ask or be refused
* Changed a hook's `"decision": "block"` to hold in more cases, so a hook that always prints one may start blocking calls
* Changed sessions that start in auto by default to take a server-managed `defaultMode` once settings load, or Manual if settings fail with no stored copy and policy fails or requires it
* Changed auto mode for organizations with the Claude Code + Cowork HIPAA configuration: on a direct Anthropic API connection, the server-side classifier now checks actions, as for other organizations
* Changed the Bash sandbox to keep its state in some cases during a session, until you run `/sandbox` or `/cd`; Bash may ask first
* Changed sandboxed commands on macOS, Linux and WSL to no longer write to some sensitive home folders by default; some can be allowed with `sandbox.filesystem.allowWrite` in user or managed settings
* Changed the Bash sandbox to set aside unexpected entries in a repository's `.git` folder after a command
* Changed the Bash sandbox on Linux and WSL to create some missing `--add-dir` folders before each sandboxed command, so commands that create them can fail, skip, or land inside them
* Changed commands that a permission hook or SDK host rewrites while approving to stay in the sandbox if the original was checked as sandboxed; the approver can add `dangerouslyDisableSandbox: true`
* Changed `claude mcp serve` to ignore `sandbox.excludedCommands`
* Changed `/rewind` on macOS, Linux and WSL to leave some files untouched and report them as skipped when the sandbox is on
* Changed the Bash sandbox to ask before some lines that set environment variables when auto-allow is off; unattended runs can refuse them
* Changed Claude's file tools to refuse writes to Claude Code's sign-in files, such as `.credentials.json`
* Changed the Bash permission check to ask before more commands reach Claude Code's sign-in files
* Changed some file tools to refuse some device and process files
* Changed some `cp` and `mv` commands to ask first
* Changed some tool calls in bypass permissions mode to ask for approval, or be denied where no one can be asked
* Changed the Bash permission check to ask about some commands with very long values it can't finish checking, or to refuse them where a deny rule may apply or no one can answer
* Changed subagents isolated in a worktree to refuse, in any repository, some git commands in Bash that can rewrite branches shared with your checkout; sessions are not affected
* Changed `ExitWorktree` to refuse removing a worktree while a background subagent or shell command may still be running in it, unless Claude passes `discard_changes`
* Changed the computer use macOS permissions panel to ignore j and k; the arrow keys and Ctrl+P/Ctrl+N still move the selection
* Changed the PowerShell tool to ask before some more commands; unattended runs refuse them unless an allow rule, auto mode or bypass permissions mode allows them
* Changed the PowerShell tool to ask about some more commands, even in bypass permissions mode, and to refuse some of them
* Changed some malformed PowerShell commands to be denied
* Changed some PowerShell tool commands that define a function named like a built-in command to be refused, so Claude can rename it
* Changed auto mode to ignore some wildcard shell allow rules, such as ones that name no program or that start with `$HOME`, so the safety check decides those commands
* Changed auto mode to judge wildcard allow rules whose program is a Windows backslash path, so those calls can be blocked; exact rules keep their allow; we plan to restore rules that start with `.\`
* Changed a managed `autoMode.environment` list without `"$defaults"` to replace every built-in entry in Claude Desktop and Agent SDK apps too; add `"$defaults"` or copy the sensitive-target ones
* Changed `--add-dir` and `/add-dir` in local terminal sessions to show the trust prompt for a folder you have not trusted yet; `claude --bg` refuses such a folder
* Changed self-hosted runners under `--trust-workspace false` to ignore more repository settings; set such values in user or managed settings
* Changed how permission answers over Remote Control and on self-hosted runners save "always allow" choices
* Changed enabled plugins that were refused for a malformed `plugin.json` display field: they now load, with their hooks and MCP servers; administrators should check the plugins they deploy
* Changed how `allowedHttpHookUrls` and `httpHookAllowedEnvVars` apply to hooks from managed settings
* Changed HTTP hooks to ignore `Content-Length` and `Transfer-Encoding` in their `headers` setting; the request's length comes from its body
* Changed plugin uninstall to also delete the files extracted from the plugin's MCP bundles (`.mcpb`, `.dxt`), unless another plugin uses the same bundle
* Changed some worktree sessions to skip some plugin settings; a notice names what was skipped
* Changed `/plugin` uninstall, remove and switch questions to lists answered with the arrow keys and Enter, or Esc to cancel; `y`, `n` and `u` no longer answer them
* Changed automatic compaction in plan mode to use the model answering you, such as Opus with `opusplan`, so it can cost more
* Changed Cowork cloud sessions to hold an organization's OpenTelemetry export until the first turn; a session that gets no message now sends nothing, so `claude_code.session.count` can fall
* Changed Claude's messages to a session on another machine to be refused when your session uses an API key, auth token, profile or workload identity beside a saved claude.ai login
* Changed `--bare` sessions on an unapproved API key: moving one to the background is now refused in most setups, and `claude --bare --bg` exits with an error if the background service lacks the key
* Changed "Continue automatically at usage limit" to stop with a notice, sending nothing, when your login changes or ends during the wait
* Remote Control: Changed how it connects through a proxy: requests now use a CONNECT tunnel, so a proxy that refuses CONNECT stops Remote Control with an error
* Remote Control: Changed the session debug logs written under `--verbose` to go to `~/.claude/child-logs/`
* Self-hosted runner: Changed Linux and macOS sessions with no `gh` to get a built-in `gh api` by default, via Anthropic, which adds their GitHub sign-in, if any; `--use-anthropic-gh false` turns it off
* Changed agent view so that quitting with Ctrl+C twice, Ctrl+D twice or `/exit` after pressing `←` in an empty conversation ends that session, instead of leaving it running for 5 minutes
* Changed `--await-initialize` to be refused with `--bg` or `--worktree --tmux`, which never read the initialize request, instead of starting without the fields it carries
* Changed worktree creation, `/teleport` and IDE checkouts to run git with a stricter `PATH`; a git filter or helper may need its full path
* Changed the card for approving a subagent's plan to two choices, "Yes, and switch to default (ask each time) for this session" and "No", chosen with the arrow keys and Enter (typed text moves to No)
* Changed the `/claude-api` skill to build agents on Managed Agents by default, unless you want to host the agent loop yourself
* Changed `/usage` in fullscreen mode to show plan limit bars before session cost for subscribers; `/cost` still starts with cost
* Changed the wording of some messages that `claude` subcommands print; JSON output is unchanged
* Changed first-run setup to preselect the "Auto (match terminal)" theme instead of Dark mode
* Changed fullscreen `/cd` to refuse "Yes" while its trust prompt doesn't fit, with a line saying to make the window taller
* Removed the tmux notice that said the mouse wheel needs `set -g mouse on` in fullscreen; the wheel scrolls without it
* Removed the spinner tip that suggested `/clear` 30 minutes into a running turn
* \[VSCode] Changed a running command's live output in the chat to look like the command card's OUT row
* \[VSCode] Changed the text of extension errors in event listeners, views and activation to stay out of the editor's own error telemetry

**59 improvements**

* Improved Bash permission checks: some commands now ask first, or are refused where no one can answer
* Improved permission checks in Code Mode; more sandboxed commands now ask or are refused
* Improved the messages shown when Code Mode can't be turned on, so they say what you can do
* Improved Bash sandbox protections on macOS, Linux and WSL
* Improved Claude's sandbox instructions on Linux to explain that a server is reachable only from the command that started it
* Improved how secrets are masked in push notifications from Remote Control and cloud sessions
* Improved `/logout` and `claude auth logout` in the terminal to retry revoking the login, and to say where to revoke it if the server doesn't confirm
* Improved Remote Control: replies from `claude remote-control`, Claude Desktop and VS Code sessions now stream to your phone or browser as they are written
* Improved typing, streaming and resize responsiveness, especially in long sessions
* Improved response time after reading or editing files, most noticeably on Windows
* Improved idle CPU use: an idle session now wakes the machine less often
* Improved CPU use when more than 20 subagents are running: token counts of background agents whose transcript isn't open now update every 5 seconds
* Windows: Improved the speed of a session's first Bash command by about a second
* Improved response time of the first message after `/compact` in git repositories
* Improved response time in Claude Desktop for messages queued while Claude finishes a reply
* Improved time to first response in Claude Desktop's new sessions: the first turn no longer waits up to 500 ms for local MCP servers whose tools load on demand
* Improved how a PreToolUse hook's `updatedInput` is kept when more than one hook answers a tool call; the rewrite now runs in more cases
* Improved the error when a PreToolUse hook exits 127, saying its check may not have run
* Improved hook failures, blocks and timeouts in the transcript: failures are now red instead of grey, a hook that stops Claude is yellow, and the reason is shown under them
* Improved the folder trust prompt, at launch and in `/cd`, to name the project settings files Claude Code will load; at launch it also marks files that run commands
* Improved the folder trust prompt to say why Claude Code exited
* Improved the message in non-interactive runs and background agents when a permission check fails with an error, so it names the cause
* Improved Claude in Chrome permission requests from a terminal session over Remote Control: on claude.ai they now name the site Claude wants to act on, also when it is already allowed
* Improved MCP tool errors in cloud sessions: when a call through the session's proxy is cut off after it was sent, Claude is told that the outcome is unknown
* Improved `/update-config` in the terminal to use about 13,000 tokens of context instead of 93,000, and a rejected settings edit to quote only the changed settings
* Improved Program Status Protocol (OSC 7501) reports: background commands, monitors and MCP tasks are listed, and a session waiting on them shows as working instead of done
* Improved Monitor: when a watch expires with no events and its command wrote to stderr, Claude is now told so and told which file holds the output
* Improved Claude in Chrome: a long `browser_batch` call now has 150 seconds to answer, up from 90, so fewer finished results are lost
* Improved `/doctor` to share findings as it works instead of staying silent until the full report
* Improved the error for a settings or `.mcp.json` file with broken JSON: it now gives the line and column
* Improved commands that are off for your provider, sign-in or an environment variable such as `DISABLE_TELEMETRY` to say why instead of "Unknown command"
* Improved the `CERT_SIGNATURE_FAILURE` connection error to name a possible cause after a CA renewal and what IT can change
* Improved the message shown when a team's pooled group budget is used up: it now says when the budget resets
* Improved the error shown when the API refuses a Console sign-in: it now says to run `/login` instead of pointing to an admin setting
* Improved sign-in prompts: pasting a verification code or a web address now says what to do instead, and the prompt stays so you can paste the right code (anthropics/claude-code#97)
* Improved the `/login` screen: the code goes in a proper text field, a rejected code says why under it, and pasting in a short window scrolls the field into view
* Improved `/design-login`, `/install-github-app` and MCP sign-in screens to match `/login`; the first two now mask the pasted code
* Improved the Claude apps gateway sign-in screens: the sign-in address is a link and `c` copies it
* Improved `/plugin` Discover and marketplace lists: they fit short windows with the cursor and key hints on screen, and Home, End, PgUp, PgDn, the mouse wheel and clicks now work
* Improved `/plugin` Marketplaces and Add marketplace: a compact list, a clearer remove confirmation, a clear text field and shorter errors when adding fails
* Improved `/plugin` Installed tab: Home, End, PgUp, PgDn and clicks now work, and hidden rows are counted
* Improved `/plugin` Errors and Stats tabs: long errors no longer fill the screen, uninstalling from an error asks first, and long skill names no longer break the table
* Improved `claude plugin`, `mcp`, `update`, `doctor` and `auth logout` output on a terminal to mark success, failure and warnings the same way (piped output keeps its old form)
* Improved wording across the terminal: `/plugin`, `/mcp`, sign-in, setup, settings, the agent view, `/teleport`, Remote Control, update messages, spinner tips, `/powerup` and `claude --help`
* Improved key hints in many dialogs and the `?` lists: they show the keys that work, in one order and wording, and fit narrow windows; deeper screens in `/hooks` and `/permissions` say Esc goes back
* Improved text fields in `/add-dir`, `/export`, `/permissions`, `/feedback`, `/install-github-app` and Bedrock and Vertex setup: one look, long text wraps, and a refused value can be corrected in place
* Improved dialogs, panels and the transcript: errors, warnings and confirmations in many dialogs start with ✘, ⚠ or ✔, and loading lines, status rows, counts and durations look and read more alike
* Improved long menus such as `/permissions`, `/resume` and `/model` to say how many rows are above and below, and the `/` and `@` menus to count hidden rows outside fullscreen and screen reader mode
* Improved list navigation: more lists wrap at both ends, checkbox lists in slash commands take Home and End, and `/permissions` says when a search finds nothing
* Improved the pickers in agent view to take Home, End and paging
* Improved agent view and the agent rows under the prompt to mark the selected row with the same pointer and color as other lists
* Improved the footer after Ctrl+C stops background agents: it now offers `↓ to resume subagent` while a stopped subagent is listed
* Improved fullscreen mode: the prompt's borders now show how many lines of a long prompt are out of view
* Improved `/autocompact` and `/scroll-speed` with a slider that shows every value, takes Home, End and (in fullscreen) clicks, and fits narrow terminals
* Improved on/off settings to read `on` / `off` in `/config`, `/memory` and auto mode setup
* Improved the send-now hint under queued messages: it now says "Queued" and no longer looks like part of your message
* Improved terminal setup to list every change before making it
* Improved alignment and spacing in `/btw`, `/help`, `/scroll-speed`, the settings error dialog and dialogs that suggest a plugin or setting
* \[VSCode] Improved Edit and Write speed: no wait for new problems on files that are not open in a tab when the editor has been reporting none for such files

**233 bug fixes**

* Fixed `cp` of a file being refused when only its source was covered by an `Edit` deny rule
* Fixed Bash commands that delete or overwrite files (`find -delete`, `cat a > b`, `sort -o`) being summed up in the transcript as a search or a read
* Fixed a misleading "Dangerous rm operation" warning in the Bash permission prompt on some commands with no rm that Claude Code can't read reliably
* Fixed background sessions losing the LLM gateway your shell exported after a crash, after a reopen from another folder, or when the background service lacks it: they now stop before any model request
* Fixed the background service ending your own processes, such as an SSH login, when a process number on its list had been reused by another user's process
* Fixed rules added in `/permissions` or at a main-conversation tool prompt, and `/add-dir` folders, looking saved when the settings file couldn't be written; the terminal now warns and names it
* Fixed a failed MCP `headersHelper`, or one not run in an untrusted folder, making other sessions start without that server, for most servers with no stored OAuth refresh token
* Fixed managed settings with certain key names stopping Claude Code from starting or affecting other managed files
* Fixed settings files with values nested thousands of levels deep crashing Claude Code or applying only some of the time; values past 64 levels are now dropped with a warning
* Fixed a settings file saved with an error mid-session being skipped silently; a warning now names the file
* Fixed the subagent model set in managed settings not applying in Claude Desktop's Code tab; it now overrides your own, as in a terminal, unless those settings also pick a provider or gateway
* Fixed sandboxed commands failing to start on Linux when the home or config directory is reached through a symlink into `/net` and sandbox settings deny reads of it
* Fixed empty placeholder files, including `.git/config.lock`, sometimes being left in the project on Linux when Claude Code was stopped during a sandboxed command
* Fixed Up then Enter answering Yes at the folder trust prompt shown under an already trusted parent folder
* Fixed an extra Enter at the end of setup accepting the offer to make auto mode the default
* Fixed a message typed over the startup auto mode offer being lost, and its Enter accepting the offer
* Fixed a note typed on a permission prompt being sent to Claude after Tab had hidden it
* Fixed PreToolUse hooks in managed settings leaving no OpenTelemetry `tool_decision` event or `permission_denials` entry when they refused a direct tool call
* Fixed letters typed over `/sandbox` or a delete question in `/permissions` moving the selection
* Fixed resumed sessions losing recent turns after a crash when the previous turn ended with an empty reply
* Fixed resumed sessions losing earlier conversation history when Claude Code ran low on memory
* Fixed a re-sent file overwriting Claude's changed copy in Remote Control and cloud sessions on Linux with no feature flags loaded: the copy moves to a `.kept-` folder, or the new file isn't saved
* Fixed a background session being killed and its request lost when you opened, stopped or removed the older session whose conversation it had resumed
* Fixed `claude purge` hiding its prompts when stdout is redirected, where one unseen Enter could delete a project's data; they now show on the terminal
* Fixed the spend limit menu removing the monthly limit without asking when Backspace and Enter were pressed as it opened
* Fixed `/rewind` restoring only some files after running `/branch` twice while a slow backup copy was still running
* Fixed `/rewind` saying "No code changes" when a shell command changed files it can't restore; a turn whose changes weren't tracked now reads "Code changes unknown"
* Fixed `/rewind`: Esc now cancels its summary, its list shows more than one past prompt in fullscreen, and a long prompt no longer hides its warning about losing later file changes
* Fixed Ctrl+C or Ctrl+D twice in `/skills` quitting Claude Code and dropping changes; it now saves and closes the panel
* Fixed the usage limit menu erasing your draft and opening while you were typing
* Fixed pasted text and images being dropped when ↑ recalls a draft cleared with Esc Esc
* Fixed an edited typed answer to Claude's question sending the old text when you moved on without pressing Enter
* Fixed going back to a question you answered from its list putting the cursor on the first option, where Enter replaced your answer
* Fixed `/feedback` and `/bug` sending the report when you typed a space on the confirmation screen, and losing the typed report after Ctrl+O or Ctrl+Z
* Fixed a prompt typed after `--add-dir`, `--allowedTools` or another list option being dropped without a message
* Fixed `/plan <description>` ignoring the description when plan mode was already on
* Fixed valid PDFs being dropped from the conversation after the API rejected a different PDF read in the same batch
* Fixed a session ending after a single failed memory allocation while drawing the screen
* Fixed compaction on Bedrock, Vertex and Foundry, and with telemetry turned off, sometimes replying to one of your messages instead of summarizing, or leaving Claude's last reply out of the summary
* Fixed image-heavy sessions on Vertex AI getting stuck on a 400 error about the request size exceeding a 30 MB limit, instead of compacting and retrying
* Fixed an error when `max_tokens` exceeded the model's limit: Claude Code now retries the request with the maximum the Anthropic API reports
* Fixed `grep` in the Bash tool silently skipping some text files
* Fixed a crashed Node or Python hook showing only the first line of its stack trace; the error is now shown, and Ctrl+O shows up to 10,000 characters of the output
* Fixed `/goal clear` or a new `/goal` not sticking when typed while Stop hooks were running and background work was still in progress
* Fixed the automatic session recap being sent after a reply billed to usage credits; `/recap` still works
* Fixed auto mode staying on its local classifier, which counts toward usage, because of a stale saved value, such as one from an older Claude Code
* Fixed "Sign in with your Console account" in `/login` replacing your Claude subscription login when the browser sign-in used your Claude plan instead of a Console organization
* Fixed `/login` ending on "Login successful" while an approved `ANTHROPIC_API_KEY` was still used; it now says requests still use the key
* Fixed "Not logged in" staying after turning on the API key in `/config`; "Not logged in", `/login` and `/status` now name an unused `ANTHROPIC_API_KEY`
* Fixed `claude auth logout` leaving credentials behind, and token refresh failing, when only a Console profile's credentials are on a drive that rejects folder timestamps
* Fixed a past conversation resumed from agent view being sent on the background service's sign-in when the service doesn't have the terminal's API key or token
* Fixed model requests failing on a one-off authentication error (401) in Claude Desktop's Code tab: they are now sent once more first
* Fixed `forceLoginOrgUUID` and `forceRemoteSettingsRefresh` startup errors telling you to sign in again when a network block page (HTTP 403) was the cause
* Fixed `claude auth login` not showing a pasted sign-in code, so a wrong paste couldn't be seen or corrected before Enter
* Fixed `/login` and `claude setup-token` showing nothing after you submit a pasted code; they now show "Finishing sign-in…"
* Fixed Esc doing nothing while the first-run sign-in waits for the browser or a pasted code; it now goes back one screen
* Fixed `/logout` in fullscreen mode exiting without leaving the logged-out message on screen
* Fixed the shell prompt being drawn over the last screen after quitting with Ctrl+C or Ctrl+D at a sign-in or first-run step
* Fixed Ctrl+C twice doing nothing on the first-run theme choice, and freezing the terminal on setup screens or a background session at its startup question
* Fixed your OFF answer to the updated terms being replaced when keys were typed while it was saving, at startup and in `/privacy-settings`
* Fixed the `/privacy-settings` toggle sometimes saving the opposite of what the screen showed on a quick double press, changing your setting on keys pressed after Esc, and not saying when a save failed
* Fixed `/privacy-settings` saving your choice on the wrong account after signing in to a different account in another terminal
* Fixed `/privacy-settings` saying "set to true" when you picked OFF right after ON
* Fixed skills and slash commands failing to load in Code Mode under auto mode when an inline `!` command needs approval; Claude is now asked to run it
* Fixed background subagents started in Code Mode failing when they preload a skill with an inline `!` command
* Fixed mods being unable to use Bash, Read and other tools through `$.tool.call` and `$.tool.check` in Code Mode
* Fixed parallel MCP tool calls reading another call's saved result when two long results arrived in the same millisecond (anthropics/claude-code#105138)
* Fixed tool search sometimes loading another MCP server's tool when asked for a tool by its exact name; you may be asked again for that tool
* Fixed MCP prompts disappearing when two servers have nearly identical names
* Fixed a tool call to an MCP server that an SDK host had just removed reconnecting to it, or reporting that it needs authentication
* Fixed Claude not being told that a remote MCP server's question was declined when the server then failed the tool call
* Fixed MCP tools with a root `anyOf` or `oneOf` showing Claude only the first branch's form of an argument; text such as `42` can now arrive as a number where another branch takes one
* Fixed Claude not being told when an approved MCP resource tool was unavailable after a cloud session's worker was replaced
* Fixed `/mcp` not showing why a local (stdio) MCP server failed to start
* Fixed Esc doing nothing while an MCP server reconnects: Esc, or Ctrl+C pressed twice, now closes the wait and the reconnect continues in the background
* Fixed Enable in `/mcp` showing no progress for a slow server, and a second Enter disabling it again
* Fixed `claude mcp add-json` answering most mistakes with "Invalid configuration: : Invalid input"; it now says what to change
* Fixed the Ctrl+C hint on a background MCP task's question saying "cancel" when the second press leaves the question to answer later
* Fixed pressing `c` to copy an MCP sign-in URL leaving a stray `c` in the paste field
* Fixed Tab and Shift+Tab not moving between fields in an MCP server's input form, and a required field there keeping its tick after being emptied
* Remote Control: Fixed a session disconnecting mid-reply when the server was briefly unavailable
* Remote Control: Fixed the QR code in `/remote-control` being cut off in short terminal windows such as 80×24
* Remote Control: Fixed terminal sessions showing as idle on your phone while background subagents were still running; Stop on your phone or the web now ends them together with the turn
* Fixed Remote Control showing a session as running while it waited on a prompt that can only be answered in the terminal, and as idle when turned on while a tool was running
* Fixed a reply in a remote session running again after a restart when Stop had been pressed while Claude Code was restarting
* Fixed Stop in cloud and self-hosted runner sessions sometimes waiting for slow MCP servers to connect before taking effect
* Fixed files Claude sends from cloud and Remote Control sessions failing at once when a proxy answers an upload with its own HTTP 502, 504 or 520 to 524; the upload now gets a second try
* Fixed claude.ai chats and Cowork tasks sometimes not sending a file after you chose "Send it" at the check for secret keys
* Fixed claude.ai chats and Cowork tasks asking about a plugin file only because it holds a Word, Excel or other zip-type file; such files are now read for secret keys first
* Fixed `claude self-hosted-runner` asking for new tokens nonstop when a refreshed token was already due, such as when the machine's clock runs ahead
* Fixed `/autofix-pr` reporting a run as cancelled when its cloud session could not be stopped; it now links the session so you can stop it
* Fixed `/teleport` hiding a session from its list in narrow terminals
* Fixed artifact publishing refusing files in a background session's temporary folder
* Fixed subagents whose `disallowedTools` lists `Artifact` still being offered artifact tools in some cloud sessions
* Fixed Claude calling a just-published artifact private when people with access to its folder can open it
* Fixed the terminal not showing an artifact's link after Claude publishes or updates it
* Fixed the main conversation of a terminal session waiting in silence for a background subagent that another subagent had messaged: it's now told which agent the subagent reports to
* Fixed background agents being told you refused their tool call when a session ended by Ctrl+C twice at the exit dialog, or after an interface crash
* Fixed Up and Esc moving the main conversation's queued messages into the prompt box of a subagent or teammate you are viewing
* Fixed the agent rows under the prompt showing an agent as busy after its turn ended: the row now says what it is waiting on, and `/tasks` names the subagent behind each background command
* Fixed stopped and failed agents looking like running ones in the agent rows under the prompt, or showing "Done" when run in parallel, and a stopped agent's last command still showing "Running…"
* Fixed an opened background agent showing a normal spinner while its requests were being retried
* Fixed the "background agents launched" line stopping at two when Claude starts three or more agents in one reply
* Fixed every earlier turn's "done" line showing "1 shell still running" while a background task ran
* Fixed subagent tool counts in auto mode including the call that delivers the agent's final report
* Fixed the welcome header outside fullscreen mode showing the session's model while viewing a subagent or teammate that runs on a different model
* Fixed images pasted while viewing a background agent arriving as the text `[Image #1]`
* Fixed long background agent and background command results wrapping under the bullet instead of lining up with their text
* Fixed `claude --worktree` showing nothing while a slow worktree is set up
* Fixed the worktree exit dialog counting a new folder as one uncommitted file
* Fixed workflow resume telling Claude every finished agent would be reused after a call failed; Claude is now told how many results were reused and where reuse stopped
* Fixed a hang on malformed glob patterns in settings, plugin marketplace entries and Grep file filters
* Fixed plugin and marketplace requests waiting forever when `ALL_PROXY` is the only proxy set and the proxy never answers; they now fail after 25 seconds
* Fixed the `/` menu, `/skills` and `/plugin` repeating rows and losing the cursor when two skills or commands in one place share a name
* Fixed search in `/resume`, `/plugin`, `/permissions` and `/config` ignoring IME input, dictation and fast typing
* Fixed the cursor disappearing after clearing a search on the `/plugin` Installed tab
* Fixed a mod's `Text` with `wrap="truncate-end"` losing rows on the terminal when it holds a line feed
* Fixed `/model` showing your saved model as "Default (recommended)": Default now names your plan's default model, and choosing it in the terminal switches you back to that default
* Fixed a first skill, command or agent created during a session not being found right away
* Fixed `/clear --help` and other built-in commands running at an idle prompt instead of showing usage; added `/help <command>`
* Fixed a half-written reply sitting frozen with no spinner while Claude Code retried after a mid-response server error
* Fixed the API retry notice sitting at "Retrying in 0s" during the next attempt, now "retrying…", and the "will retry in" countdown freezing when a reply stalled or with Reduce motion on
* Fixed the transcript dropping a few rows, or the prompt jumping up, as a reply started streaming
* Fixed a line of a long list or code block going missing from scrollback, and text jumping a row, while a response streams
* Fixed a long queued message hiding Claude's reply while it streams, and erasing it from scrollback in the classic renderer
* Fixed fullscreen text jumping when a reply finishes while you're scrolled up or after answering an Edit or Write prompt, and losing your place or jumping turns when resizing
* Fixed the fullscreen transcript going blank when searching or jumping far back, and freezing partway through a fast scroll, in long sessions
* Fixed the pinned prompt in fullscreen showing an older question while a reply streams, and being copied with the reply when you drag a selection past the top
* Fixed the screen going blank and dropping keys after picking a model in `/model`, and `/model <alias>` and `/effort <level>` briefly hiding the prompt and dropping letters typed right after
* Fixed the screen scrambling after `/tui default` in a long conversation, or when the `tui` setting changed in another window (anthropics/claude-code#94879)
* Fixed the screen freezing for seconds when showing long newly created files in the permission prompt and the Ctrl+O transcript
* Fixed some very long Bash or PowerShell commands freezing the session for seconds
* Fixed Shift+Enter or Option+Enter pressed right after a paste sending the prompt instead of adding a new line
* Fixed Up, Down, End and mouse clicks putting the cursor on the wrong row of a prompt that wraps
* Fixed undo (Ctrl+\_) losing the last words typed when pressed after deleting a line or word
* Fixed code or a diff pasted into a prompt losing its indentation in the transcript, and a pasted diff's added lines showing as removed
* Fixed `[Image #N]` landing in the middle of a word when typing right after pasting, and a pasted image not being sent after deleting its placeholder and pasting it back with Ctrl+Y
* Fixed asterisks disappearing from your own prompts in the transcript, such as `src/**/*.ts` or `2*3*4`
* Fixed `claude -p` showing nothing in the terminal while it retried an overloaded or failing API request, or when it failed with its text output redirected or captured
* Fixed Windows paths in Claude's responses losing the backslash before folders like `.claude` or `_build`
* Fixed bold text showing as raw `**` in Japanese, Chinese and Korean replies when it starts or ends with punctuation
* Fixed `/memory` opening a read-only file with no warning that changes may not save
* Fixed Claude editing `~/.claude/keybindings.json`, which has no effect in Claude Desktop, when asked to change a shortcut there
* Fixed Claude saying that an administrator can turn on Claude in Chrome when your organization's policy disables it, in apps that provide its tools such as Claude Desktop's Code tab
* Fixed the suggested next prompt sometimes being a bare tag, such as `<signal type="empty" />`
* Fixed long command output ending mid-line in the expanded view with no sign it was cut; it now names the saved file
* Fixed collapsed tool lines reading "Ran" or "Called" while still asking permission, and "Running…" or "Reading…" again when a panel opened after a call was stopped or refused
* Fixed failed, blocked or refused commands looking like passing ones in a collapsed tool line: it now shows "· 1 failed" or says they did not run
* Fixed the "done" line showing after a turn that failed or was refused at a permission prompt
* Fixed failed or refused skill and agent calls still showing "Initializing…"
* Fixed `/btw` showing only a lead-in such as "Let me check that file." with no notice when the model tried to use a tool (anthropics/claude-code#90314)
* Fixed long `/btw` answers looking finished and ignoring PgUp, PgDn, Home, End and the mouse wheel
* Fixed `/resume` search saying "No sessions match" for older sessions that exist, and a typed number opening a session instead of searching
* Fixed pressing Ctrl+R again in fullscreen prompt search not moving to the next older match
* Fixed Tab not completing file names without a slash in shell mode (`!`), and completed paths with spaces or shell characters not being quoted
* Fixed a rebound `chat:submit` key doing nothing while the slash command or @ file menu was open
* Fixed holding Esc over typed text opening Rewind after the text was cleared
* Fixed Esc over typed text cancelling a pending `/loop`
* Fixed "Esc again to clear" staying on screen after a second Esc would no longer clear the prompt
* Fixed typing landing in the wrong place in a question's note after going back to it or editing it in an external editor
* Fixed the "paste again to expand" hint hiding the mode and "esc to interrupt" after a paste was sent or deleted
* Fixed "paste again to expand" hiding the middle of a paste longer than 10,000 characters in fullscreen mode, and a prompt collapsing while you type past that length
* Fixed the arrow keys and `q` not working in a pager that `claude --help` is piped to, as in `claude --help | less`
* Fixed Claude Desktop's Code tab blaming the internet connection when a certificate's signature couldn't be verified
* Fixed Web Search showing nothing while its request was being retried
* Fixed desktop notifications not being sent inside tmux (with `allow-passthrough` on), or to iTerm2 over SSH, on the default setting
* Fixed `/copy` and `/export` saying "copied to clipboard" over SSH when the terminal may not have copied anything
* Fixed `/usage-credits` saying "Request sent to your admin" when the request was refused; people who have billing access themselves are now pointed to the usage settings page
* Fixed the transcript share question for Pro and Max users staying open after the next message, `/clear` or `/resume`
* Fixed an upgrade hint appearing under an old usage limit message after the limit had reset
* Fixed the effort level notice reappearing after every permission prompt or dialog, and the usage limit warning and other notices not appearing while the context warning showed
* Fixed `/tui default` saying it had switched back to the classic renderer when a setting kept fullscreen on; after a `/tui` that can't switch, Claude Code now says what keeps the renderer
* Fixed a new account's first session using a different renderer from later ones
* Fixed Reduce motion and Show tips in `/config` applying only to the current folder
* Fixed typing and spinners redrawing the whole pane in tmux 3.7
* Fixed Option+T typing † instead of toggling thinking over SSH from iTerm2 when Option isn't set as Meta
* Fixed `/terminal-setup` not naming the tmux settings that Shift+Enter needs, and promising Shift+Enter in Windows Terminal before 1.25, where it sends the prompt
* Fixed Program Status Protocol (OSC 7501) terminals showing a finished turn after idle compaction, or no status for background sessions opened with `claude agents`, `claude attach` or `--resume`
* Fixed terminals that support the Program Status Protocol (OSC 7501) not seeing Claude Code as waiting on you while the folder trust prompt is open (anthropics/claude-code#105801)
* Fixed the terminal progress bar showing Claude as working while it waited for your answer or was suspended with Ctrl+Z, and disappearing in Ghostty after 15 seconds while Claude was still working
* Fixed fullscreen giving no sign that a permission prompt or question was waiting while you were scrolled up
* Fixed the fullscreen tool group headline naming a finished or queued call instead of the running one
* Fixed finished tool groups in fullscreen counting a search or listing also as a shell command, and the tool timer there counting time at a permission prompt or queued behind another command
* Fixed a multi-line shell command filling the screen in fullscreen while it runs
* Fixed `!` shell commands showing no output for their first three seconds
* Fixed a running command showing no output or timer when its collapsed row was clicked open in fullscreen mode
* Fixed the jump-to-bottom pill disappearing in fullscreen while more of the reply was still below
* Fixed the prompt disappearing in short fullscreen windows while a survey or notice showed above it
* Fixed the custom status line disappearing and the screen jumping on Ctrl+C, in `!` shell mode and while pasting an image
* Fixed a custom status line keeping its old width, folder and session name after a terminal resize, `/cd` or `/rename` (anthropics/claude-code#107291)
* Fixed "esc to interrupt" missing beside a custom status line and showing while Esc would go to a panel or footer item
* Fixed mouse escape codes being typed into the shell after exiting fullscreen mode
* Fixed the Ctrl+Z message printing over the prompt box outside fullscreen
* Fixed `claude logs` painting over and mixing with what was already in the terminal
* Fixed the spinner tip flashing back and the screen bouncing as a reply finished
* Fixed the "Reading 1 file…" line blinking out and the prompt jumping when a tool call finished streaming
* Fixed the `claude --resume` session preview being garbled and not scrolling in fullscreen mode
* Fixed Esc not leaving the "Connect to your IDE automatically?" question in `/ide`, where Ctrl+C twice quit Claude Code
* Fixed first-run terminal setup saying nothing about what it changed or could not set up
* Fixed `/status` showing installation warnings twice
* Fixed the footer's PR badge showing the previous branch's pull request after switching branches
* Fixed the "Pushed to" summary naming the fetched branch when a command fetched or pulled first, and "Merged PR" or "Closed PR" showing when `gh` refused the action and the exit code was hidden
* Fixed URLs that wrap over several lines not being clickable in terminals with link support that Claude Code doesn't recognize, and labeled links in the Rex terminal
* Fixed the Ctrl+O transcript hinting Ctrl+B to background a command in fullscreen, where it pages up, and showing no sign that Claude is still working
* Fixed the Ctrl+R search, the model picker, plan approval, question previews, background shell output and `/plugin` install choices being cut off in short fullscreen windows
* Fixed the `/context` grid, API errors such as "Credit balance too low", "Waiting for API response" and retry notices, "esc to interrupt" and "Interrupted" being cut off or jumbled in narrow terminals
* Fixed wide tables breaking apart in plans and subagent prompts, cutting short words in half beside a long cell, and showing stray words and blank rows when drawn as label and value lists
* Fixed code keywords, added diff lines, the slow-reply spinner and "thinking" being hard to read in some themes and terminals
* Fixed code in diffs and file previews being invisible when the theme and the terminal background differ
* Fixed the unused part of `/usage` bars looking full in the light and ANSI themes
* Fixed the `/effort` slider ignoring mouse clicks in fullscreen mode
* Fixed text being drawn out of place after skin-tone or joined emoji, symbols such as ✌ and ☝, and Hindi, Tamil and other Indic vowel signs in terminals that draw them wider
* Fixed joined emoji pushing rows out of place in GNU screen
* Fixed the last item of JSON lists and right-aligned numbers losing their indent in command and tool output
* Fixed diffs numbering "No newline at end of file" as a line of code, which shifted the line numbers after it
* Fixed long single-line messages showing "(0 lines hidden)" instead of how much text is hidden
* Fixed notebook edits showing no tool row when Claude left out the cell type or deleted a cell, and showing `@undefined` when inserting a cell at the top
* Fixed the "Switch model?" and "Change effort level?" questions showing no key hints
* Fixed the `?` shortcuts list running its columns together in narrow terminals and being cut off at the bottom in short fullscreen windows
* Fixed leftover hint text in screen reader mode on macOS and Linux after closing the `/permissions` search when the rule list was taller than the terminal
* \[VSCode] Fixed "Rewind code to here" in a forked conversation sometimes undoing one turn too many and deleting files created in that turn
* \[VSCode] Fixed the Sandbox dialog creating empty files and folders in the home directory and the project's `.git` folder while the sandbox is off
* \[VSCode] Fixed the saved sign-in being lost on some networks
* \[VSCode] Fixed sign-in ending when a verification code, a web address or a code from another sign-in attempt is pasted; the panel now says what to paste instead
* \[VSCode] Fixed the sign-in screen showing briefly each time a panel or window opened while signed in to Console without an API key
* \[VSCode] Fixed the usage-limit banner's "Request more" button for Team and Enterprise members coming back after each press without sending anything, after you signed in again during a session
* \[VSCode] Fixed `/ide` in a second Claude Code session silently losing the editor connection back to the first session; the newest connection now wins and the displaced session shows how to switch back
* \[VSCode] Fixed saved memories not being listed in the Memory dialog, or RAM use growing without end, when the memory folder held symlink loops, and a hang when it held a named pipe
* \[VSCode] Fixed a running command's live output stopping after one failed read
* \[VSCode] Fixed "Open in Terminal" showing only the shell's error when `claude` could not be started: in bash, zsh, fish and Git Bash, a notice now explains why and links to the install guide
* \[VSCode] Fixed the panel showing no "Open artifact" link after Claude publishes an artifact
* \[VSCode] Fixed the prompt suggestion hiding the "attach selected text" hint while the chat panel is unfocused
* \[VSCode] Fixed buttons with no visible border in the high-contrast themes, and the dark welcome art on the sign-in screen in Light High Contrast

**2.1.325**

November 13, 2026

**Added**

* Added a spinner tip in VS Code and similar integrated terminals about re-running a notebook cell, shown once Claude has read or edited a Jupyter notebook
* Added a line under the error shown when your organization's policy blocks a request, saying how to continue: run `/rewind` and change the message, or run `/clear`
* Added a note for Claude when a sandboxed `git checkout`, `git stash` or autostash pull cannot update protected files such as those in `.claude`
* \[VSCode] Added prompt suggestions wherever the terminal shows them: Tab accepts the suggested next prompt; `promptSuggestionEnabled: false` in Claude Code's settings.json turns them off
* \[VSCode] Added a Console sign-in that creates no API key
* \[VSCode] Added a field to paste the redirect URL when signing in to an MCP server from the panel in SSH, WSL and container windows

**Changed**

* Changed sandboxed Bash commands to follow the normal permission flow by default; set `sandbox.autoAllowBashIfSandboxed: true` to keep running them without prompts
* Changed managed settings that turn the sandbox on: to keep commands running without prompts, set `sandbox.autoAllowBashIfSandboxed: true` in your highest-ranking managed source
* Changed read-only git commands to ask first in a repository that isn't the project's or one you trusted; name it with `--add-dir`, not the `additionalDirectories` setting, to run them without prompts
* Changed scheduled tasks and `/loop` to ask before running a skill that declares `allowed-tools` or hooks; add `Skill(name)` to `permissions.allow` to run it unattended
* Changed "Always allow" in Desktop, IDE and SDK hosts: a rule alone is offered only when saving it would allow that command again, so a scheduled task that relied on one can now wait for you
* Changed the sandbox to refuse sandboxed writes to `.claude` settings, skills, agents, commands and hooks in added directories, as it does in the launch folder
* Changed worktree isolation: an isolated worktree session or agent is now refused `git bisect run`, `git maintenance register|start` and `scalar`'s set-up commands, and is told what still works
* Changed plugin MCP bundles (`.mcpb`, `.dxt`) to unpack under the plugins directory, not `.mcpb-cache` in the plugin's folder, so read-only plugin folders load; one fetched by URL downloads again once
* Changed plugins of a remote marketplace that managed settings declare, enable and list in `prependPlugins` or `appendPlugins` to count as the organization's; `pluginDigests` is deprecated and ignored
* Changed plugin loading to skip, and `claude plugin validate` to report, some unsafe paths and links in a plugin's folder
* Changed nested skill loading: `.claude/skills` folders in `--plugin-dir` plugins no longer load from a session started above them; start Claude Code in the plugin folder instead
* Changed EnterWorktree to refuse a `WorktreeCreate` hook path that goes through a symlink inside the project; have the hook print the real path
* Changed tmux and iTerm2 teammates, and new sessions from the agents view opened with ←, to start in the session's folder instead of where the shell last ran `cd`
* Changed prompt suggestions in the terminal to refresh less often after 8 turns in a row started by background or scheduled tasks, saving usage until you press a key or return to the terminal
* Changed Esc on a background MCP task's question to "answer later": nothing is sent to the server, and the question stays in `/tasks`
* Changed `CLAUDE_CODE_MAX_CONTEXT_TOKENS` to also set the context window of unrecognized model IDs that start with `claude-`, such as a gateway's `claude-sonnet-latest`
* Changed `/login` to ask for permission to change your privacy settings
* Changed `/cost`, `$.session.usage()`, `--max-budget-usd` and the cost and token metrics to count a mod's `$.model.complete` and `$.model.classify` calls
* Changed the programs that Claude Code's sandbox starts for its own use, such as its network bridge, to run without Claude Code's sign-in tokens and API keys in their environment
* Changed ripgrep, local git commands and the sandbox runtime's own helper programs to run without the mTLS client key's passphrase in their environment
* Remote Control: Changed `/resume` and `/teleport` to disconnect first when the connected session has a share link, or when that can't be checked; run `/remote-control` to connect again
* Changed Claude Code on the web, cloud scheduled tasks and Cowork cloud sessions to start despite `sandbox.failIfUnavailable`: the hosted container has no command sandbox
* Changed requests for settings, permission rules, hooks or status over a cloud or self-hosted session's connection to return less or be refused; what applies in the session is unchanged
* Changed `claude -p` with no cached account data to wait for that data before its first request, so a first run in a clean environment can start a few seconds later
* Changed Claude's instructions to keep files you'll want out of its temporary scratchpad folder, which can be cleared
* Changed marketplace `ref` to accept the full ID of any commit on a branch or tag; clients before this version can't clone such a pin, so a marketplace pinned this way stops loading there
* Changed plugin marketplace and plugin downloads to use a CONNECT tunnel when `ALL_PROXY` is the only proxy set; a proxy that refuses CONNECT now fails them
* Changed `-p` and SDK runs in a worktree or submodule mounted into a container to apply `.claude/settings.local.json` allow rules only once the folder is trusted
* Changed self-hosted runners to refuse a session whose session folder or repository path is a symbolic link, other than a `checkout` hook's checkout
* Removed "ask your admin to raise it" from spend limit and shared budget errors in cloud sessions and under Remote Control
* \[VSCode] Changed the install link's marketplace confirmation button to "Trust marketplace and continue"

**14 improvements**

* Improved subagents cut off at the output token limit: they are now asked for the whole answer again, more briefly, instead of returning only its end
* Improved startup with a keyless Console sign-in or other Anthropic profile login: a token that is still valid is read without waiting for the credentials lock
* Improved the account email check: it now also refuses your email as a client's identity in scripts a command runs, file writes, web fetches and MCP calls
* Improved the `HTTPS authentication failed` message for private plugin marketplaces: it now says git's terminal prompts and askpass programs are disabled, and it also appears with newer git versions
* Improved the add-marketplace confirmations, plugin recommendation prompts and plugin install warning to say that plugins can run code on your computer, with access to your files and shell
* Improved the `claude --desktop` sign-in error to name the API key, provider or setting that stops a Claude account sign-in from working
* Improved the `/voice` "No audio detected" message on macOS and Windows: it now says where to pick your microphone
* Improved MCP tasks: Claude is now told when a task is waiting for your answer, and can point you to `/tasks`
* Improved `claude remote-control`: it now exits with status 4 when it stops by itself (single-session runs still exit 0) and 69 when it can't register, so a service manager can start it again
* Improved the messages shown when a background session can't use its session's API key or token: they no longer suggest adding the key to settings
* Improved the bundled dataviz skill's part-to-whole advice for static images and for parts with a natural order, such as age bands
* \[VSCode] Improved the note shown for an untrusted folder: it now says why the extension is off and how to turn it on
* \[VSCode] Improved the error shown when the system refuses to run Claude Code: it now says your IT team can allow a blocked program
* \[VSCode] Improved the sign-in card to say what to do when the browser shows a connection error for localhost

**88 bug fixes**

* Fixed a security issue in how zstd-compressed responses are decoded
* Fixed `/security-review` and skills' inline git commands stopping with an error in worktrees of bare repositories, `--separate-git-dir` checkouts and Android `repo` checkouts
* Fixed subagents with their own model being moved to the plan-mode model when the model setting is `opusplan` or `haiku`
* Fixed subagents on a different model sizing file reads and MCP results with the main session's model
* Fixed sessions on many third-party gateways and Foundry stopping with a context length error on every turn instead of compacting
* Fixed recent turns sometimes going missing from a resumed session after Claude Code stopped without a clean exit
* Fixed shell commands running in the launch directory after the working directory was deleted; the command now fails with a message and can be re-issued
* Fixed an approved plan edit being lost when the `plansDirectory` folder can't take it: the plan is now saved in the default plans folder, and a warning says where and why
* Fixed a saved `sonnet[1m]` model setting being rewritten on a new install to a model id the API rejects
* Fixed focus view hiding the reply to your prompt when a scheduled task replied after it
* Fixed the prompt sometimes missing from a background subagent's view when fullscreen is off
* Fixed long options in lists and permission prompts being partly overwritten when they wrap, and first-run screens losing lines on narrow terminals
* Fixed startup warnings about permission rules and the "N MCP servers need authentication" notice being recorded as seen when they were scrolled out of view
* Fixed the welcome header showing control characters or splitting across lines when an agent's name or the working folder contains them or a line break
* Fixed the red error shown when Claude tries a command only you can run: a dim line now says it runs only when you type it at the prompt
* Fixed `/stats` showing an Active days total that was one day too high
* Fixed `/insights` saying a report was ready when no session qualified for analysis, and writing two values into its HTML report without escaping them
* Fixed `/voice` saying voice mode changed when managed settings, `--settings`, or the project's `.claude/settings.json` or `.claude/settings.local.json` kept it as it was; it now says what holds it
* Fixed the IDE welcome dialog showing Cmd+Esc for Quick Launch on Windows and Linux
* Fixed Slack app tips showing when your organization's policy denies cloud sessions
* Fixed `claude purge` hanging silently when there is no terminal to read keys from, and its project picker and `-i` prompts ignoring the keyboard when stdin is piped
* Fixed `claude plugin eval --output-dir ''` writing the report into the current folder; it now exits with an error
* Fixed `claude -p` text output on a terminal passing control sequences other than text styling; pipes and files are unchanged
* Fixed leftover `.oauth_refresh.lock.owner.tmp.*` files piling up in the config directory
* Fixed `/fast` saying "Fast mode has been disabled by your organization" under the keyless Console sign-in, where Claude Code had not asked the server
* Fixed `/model` saying that your organization restricts a model when Claude Code could not check that, for example with no network
* Fixed "Sign in with your Console account" in `/login` replacing your existing login when you pressed Esc right after the browser step
* Fixed the browser showing the sign-in success page in some cases where sign-in failed or was canceled
* Fixed `claude auth status` and other short commands leaving a lock behind on a Console profile, which made the next session hang for about a minute
* Fixed background sessions started on your claude.ai login using (and billing) an API key or token from the shell that started the background service
* Fixed more cases of a session moving to another sign-in in the background; these moves are now refused, with a message saying what works
* Fixed a second Enter in the exit dialog stopping background work after the move to the background was refused
* Fixed token counting on Amazon Bedrock sending the conversation to Bedrock when the `allowedProviders` managed setting does not allow it
* Fixed AWS `credential_process` helpers and Google Cloud default credentials failing when Claude Code is started without a `HOME` environment variable
* Fixed a session sometimes going back to an earlier permission mode after a subagent's plan was approved
* Fixed one invalid value in an Agent SDK `applyFlagSettings()` call silently discarding all settings from earlier calls; a call that would do this is now refused with an error
* Fixed sessions showing as waiting for input when a finished pull request only needed your own review or merge
* Fixed an unrecognized `teammateMode` settings value being ignored without a warning: `claude -p`, the startup warning and `claude doctor` now list it as a skipped entry (still not applied)
* Fixed `--worktree` skipping a `WorktreeCreate` hook from a plugin in `CLAUDE_CODE_PLUGIN_SEED_DIR` on the first run in a new home directory
* Fixed brief-mode sessions, such as Dispatch, sending a reply again after the turn had already replied
* Fixed Claude saying a working Atlassian, Asana or Sentry connector had failed in cloud sessions when a plugin listed it at a different URL
* Fixed Claude Desktop and SDK sessions listing a folder's own MCP servers (`.mcp.json`, local) as host-added or not at all, and not connecting WebSocket ones, after a folder move or pre-warmed start
* Fixed `/mcp` still listing a plugin's MCP server after a plugin reload removed it while it was connecting
* Fixed an MCP server staying "needs authentication", and its `mcp_tool` hooks being skipped, after a token refresh that was refused only for a moment
* Fixed MCP elicitation requests being cancelled without asking in headless mode after a server's connection was replaced during a tool call
* Fixed MCP tool calls from an SDK host answering "Not connected" after a tool call had reconnected the MCP server
* Fixed an MCP task getting stuck after its question was closed with Esc or asked again: the footer now says it needs your input, and Enter in `/tasks` shows the question again
* Fixed background MCP tasks that stopped updating after another call to the same server lost the connection, when a later call reconnects
* Fixed a background MCP task's question opening over a message you were still typing; it now waits until you send or clear the draft, and the spinner and turn timer keep running
* Fixed `worktree.sparsePaths` and sparse plugin and marketplace clones leaving out the repository's root files on older git versions, such as 2.34
* Fixed self-hosted runner sessions with several repositories being unable to use a repository added mid-session
* Fixed Claude asking for permission before reading your own artifact or its data
* Fixed deny and ask permission rules and hooks for the Artifact tool not applying in some cloud sessions
* Fixed Code Mode scripts ignoring a worktree entered with `EnterWorktree`, writing `~` paths into the project, and leaving `/mcp` showing an MCP server as connected after its sign-in expired
* Fixed words typed with a Yes at a permission dialog or plan approval not reaching Claude in Code Mode
* Fixed Claude starting work by itself when you resumed a session that ended during a Code Mode script; it now waits for your next prompt
* Fixed a missing OpenTelemetry `user_prompt` event for a message sent while tool calls run. The event has `delivery.mode: "mid_turn"` and the running turn's `prompt.id`
* Fixed the OpenTelemetry `user_prompt` event leaving out earlier messages' text when queued messages merged into one turn in VS Code, or when one message had an image
* Fixed a slash command's `allowed-tools` grants applying to background agents woken during or after its turn
* Fixed `/feedback` and `/bug` to upload other sessions only when they were recorded by the signed-in account or organization
* Fixed relative deny and ask permission rules (e.g. `Read(./.env)`) no longer covering the project after a `cd`; they now also apply in added directories
* Fixed deny and ask permission rules starting with `mcp__plugin_*_` missing a plugin's MCP server or tool spelled in another letter case
* Fixed deny rules not being applied to a permission approval that arrives after Claude Code restarts, in self-hosted runner and `claude remote-control` sessions
* Fixed a case where a committed `.claude/settings.local.json` could be treated as the user's own when Claude Code was started in certain subfolders of a repository
* Fixed some deny and ask rules not applying to certain Bash commands
* Fixed a gap in Bash permission checks where some compound commands could run without asking; these now ask for permission
* Fixed a case where a Bash allow rule could run a different program than the one it names
* Fixed a connector tool's approval prompt in cloud sessions being answered automatically while plugins were still loading
* Fixed some subagents changing an artifact that people outside your organization can see, or uploading files to it, without asking first when an allow rule is set or uploads were approved earlier
* Fixed some artifact publishes skipping the confirmation for pages that people outside your organization can see when "don't ask again" had been chosen for Artifact
* Fixed auto mode judging only the first change to an artifact that people outside your organization can see; its yes now covers that change alone
* Fixed a managed `strictPluginOnlyCustomization` lock on agents and skills not taking effect in sessions that were already running
* Fixed sandboxed commands being able to write to the native updater's download folder in some cases
* Fixed a case where the Bash sandbox did not fully protect a worktree's settings and hooks
* Fixed a case where the Bash sandbox did not fully protect a linked worktree's shared git folder
* Fixed `/teleport`'s stash choice in some unusual git states: it now stops and says what to do
* Windows: Fixed a start-up stall that could last about a second when a PATH entry sits under a folder your account cannot open
* Fixed `/resume` on Windows refusing or hiding sessions whose folder was recorded with a different drive-letter case or slashes
* Fixed an in-session `/resume` on Windows dropping a project's saved trust when the session was recorded with a different drive-letter case
* Linux: Fixed sandboxed Bash commands failing with `bwrap: Can't create file` when the working directory was below an `allowRead` folder inside a `denyRead`, such as under a symlinked home directory
* Fixed Claude Desktop's third-party deployments staying on "Stopping" until a token renewal finished (once it includes this version)
* \[VSCode] Fixed the model picker's check mark staying on the old model after Claude Code restarted on another model or the model was switched over Remote Control
* \[VSCode] Fixed the effort selector offering levels above the effort cap set by your organization or the `maxEffortLevel` setting
* \[VSCode] Fixed the sign-in screen offering sign-ins that the managed `allowedProviders` setting refuses
* \[VSCode] Fixed the permission prompt for MCP tools not saying why Claude Code asks when a safety check raises the question
* \[VSCode] Fixed the message for organization settings that couldn't load saying to run a command again; it now says to try again, matching the tab's Retry link
* \[Claude Code on the web] Fixed new cloud sessions cutting MCP tool descriptions loaded through tool search at 4,096 characters; the limit is now 16,384, as in other Claude Code sessions
* \[Claude Tag] Fixed artifact links pasted in Slack getting no card when the poster's Claude sign-in had expired in a workspace their organization doesn't manage; a plain card now appears

**2.1.323**

November 12, 2026

**Added**

* Added Code Mode, an experimental opt-in in which Claude writes JavaScript to call its tools; see [https://code.claude.com/docs/en/code-mode](https://code.claude.com/docs/en/code-mode) to turn it on, or to turn it off for an organization
* Added `engines["claude-code"]` to `plugin.json`: plugins outside their stated Claude Code version range are not installed, updated or loaded, and install and update pick the newest version that fits
* Added type checking of a plugin's TypeScript hooks module to `claude plugin validate`; each finding is a warning, and `--strict` fails on it
* Added to `claude plugin validate` the `$` nouns a mod's `engine.create` hook adds, withholds or replaces
* Added support for `CLAUDE_CODE_AUTO_MODE_MODEL` in managed settings for Claude Desktop sessions on third-party providers (takes effect once Claude Desktop includes this version)
* Added an options menu (stop, switch to usage credits, upgrade) when a model needs usage credits that are turned off or used up
* Added a progress heartbeat every 30 seconds while hooks run long in `claude -p` and SDK sessions, so a host such as Claude Desktop won't end the turn as hung (once it includes this version)
* Added `.docx` support to Artifact tool asset uploads
* Added a `/diff to close` hint to the diff panel, and the keys that focus and close a panel to the `?` shortcut guide
* Added a start-up warning for Bash allow rules with a `*` in a variable's value, such as `Bash(PORT=* npm run dev)`
* Added a warning when a plugin's language server can't start, naming the server and what to check
* Added a one-time startup notice naming `CLAUDE_CODE_PERFORCE_MODE` when Perforce settings are found and the mode is off
* Added `CLAUDE_CODE_DISABLE_AGENT_PROGRESS_SUMMARIES` (available since 2.1.318): set it to `1` to turn off subagent progress summaries and the requests that write them (anthropics/claude-code#86879)
* Added `CLAUDE_CODE_RESUME_HINT_COMMAND`, which a program that starts Claude Code can set to have the exit hint name its own resume command
* Added `unsetOptionCount` to the `claude plugin install --json` result: how many `userConfig` options are not yet set
* Added `isPromptCovered` to the props a mod's pane is drawn with, telling it when a dialog or a field above the prompt covers the prompt
* \[VSCode] Added a Claude Code trust prompt before the first session in a folder you haven't trusted; declining leaves the folder's settings and MCP servers unused
* \[VSCode] Added the live output of a running Bash or PowerShell command to the chat, under the command's card
* \[Claude Code on the web] Added a failure notification when a scheduled task's run can't start because its settings require a sandbox that isn't available where it runs
* \[Claude Code on the web] Added the No repository option to the repository picker for new sessions on a self-hosted environment
* \[Claude Code on the web] Added a warning to a cloud session's Delete dialog when deleting it will pause scheduled tasks that run in that session
* \[Remote Control] Added a Try again button to the error shown when the computer running your session is signed out of Claude Code
* \[Claude Tag] Added Claude Tag sessions started in Slack to the Compliance API on Enterprise plans, in beta: list the sessions and read their transcripts
* \[Claude Tag] Added a confirmation step when an admin turns off Claude Tag for the organization, with a dialog that says what stops
* \[Claude Tag] Added a Retry button to a Slack channel's Configure page for when its settings fail to load
* \[Claude Tag] Added a Scope filter to the Network events tab of Claude Tag's Activity page, so admins can download one scope's events instead of the whole organization's
* \[Code Review] Added a Download CSV button to Code Review admin settings: export review costs per repository by month, week or day, for one repository, one GitHub organization or all

**Changed**

* Self-hosted runner: Reverted the exit code of an on-demand runner whose work order was superseded to 1; 2.1.321 and 2.1.322 had changed it to 0
* Changed `/security-review` to ask before Claude runs it, and skills' inline git commands to stop in bare-repository worktrees and similar folders until you allow them, outside auto mode and bypass
* Changed how many messages each of your sessions on the same machine can send the others without a prompt from you, from about 20 to 100,000
* Changed the number of messages a Claude Desktop Code tab session can send to your other sessions before it waits for you to type again from 20 to 100,000
* Changed organization settings and policy requests to no longer use a proxy set only by `ALL_PROXY`; set `HTTPS_PROXY` if your network needs a proxy for them
* Changed the context window assumed for a model ID that Claude Code doesn't recognize from 200K to 1M; use `/autocompact` to compact earlier, or `CLAUDE_CODE_DISABLE_1M_CONTEXT=1` to keep 200K
* Changed sessions on other vendors' models with a smaller window: once full, they can fail every turn until `/clear`, so set `CLAUDE_CODE_DISABLE_1M_CONTEXT=1` before they fill
* Changed Claude Code's own ripgrep and most internal git commands to run without most of its sign-in tokens and API keys, so a credential helper or hook under such a git command no longer finds them
* Changed `MCP_SDK_GENERATION=v1` to run the v2 MCP client in a compatibility mode (earlier handshake, relaxed OAuth sign-in checks), because the v1 MCP client is removed
* Changed the tool Claude uses to finish an MCP server sign-in so that it asks you to confirm, even in bypass and auto modes; where nobody can be asked, such as in `dontAsk` mode, use `/mcp`
* Self-hosted runner: Changed a session at a connector's approval prompt or sign-in inside a running tool to be released as paused at the idle or lifetime limit; a late answer resumes from a fresh clone
* Changed artifact updates to ask first, even under an allow rule, when people outside your organization can see the artifact or Claude can't check who can
* Changed `glab config set` without `--global` or `--host`, and `glab config edit --local`, to fail read-only inside the Bash sandbox; run them outside it
* Changed the Bash sandbox on macOS, Linux and WSL to ignore write access granted through a symlink in a writable folder that leads elsewhere or to a missing path; grant the real path instead
* Changed "don't ask again" so an allow rule that looks like it holds a secret, or would be saved to a `settings.local.json` that git tracks, lasts for the session only and isn't saved
* Changed the sandbox on macOS and Linux: `git worktree add`, `move` and `remove` now fail read-only, as do commits in a worktree the session wasn't started in or given, even one inside the project
* Changed start-up to stop when a `--settings` file isn't valid JSON and has a `sandbox` key, even one that turns the sandbox off
* Changed what happens when a tool's permission check fails with an error after a `PreToolUse` hook returned "allow": Claude Code now decides the call as if no hook had answered
* Changed what happens when a tool's permission check fails on input that a `PermissionRequest` hook rewrote: Claude Code now asks again, or refuses the call where nobody can answer
* Changed the GitLab merge request badge to show only for the repository a sandboxed session opened in
* Changed the `claude mcp add --help` example to a local command
* Changed mods: a `*`, namespace or negated hook on `engine.create` now only observes. To add or withhold a `$` noun, hook `engine.create` by name
* Changed `claude plugin validate` to fail a mod whose `engine.create` hook isn't written in the one accepted form; installed mods keep loading
* Changed marketplace and plugin installs to fail when a git submodule isn't on the commit its repository records
* Changed project (`.mcp.json`) MCP server approvals to match the server's exact name; an approval entry written in another spelling now asks again
* Changed self-hosted runners under `--trust-workspace false` and VS Code sessions in an untrusted folder: the repository's settings can no longer disable your hooks or turn plugins on or off
* Changed `tool.list` plugin hooks so the tools they add or remove apply to the model and every agent
* Changed `claude plugin install` and `/plugin` to show a warning instead of success when a plugin's install command writes to stderr
* Changed claude.ai chats and Cowork tasks to check a plugin file for secret keys before sending it, and to ask first if it may hold one
* Changed `claude rm` and the agents view to say a session is removed from the list, not deleted; `claude rm` help says the conversation is kept and `claude --resume` lists it
* Changed `/stickers` to say that the sticker pack is all claimed for now, instead of opening a page in the browser
* Changed a managed settings `policyHelper` to no longer take environment variables from user or `--settings` files; set what it needs in managed `env` or the launching shell
* Changed a `/skill` or `@file` typed between two files picked in claude.ai or the desktop app, or after a picked file and a link, to no longer take effect
* Changed split-pane agent teammates to check that requests come from their team lead: one that outlives its lead has its asks refused, and plan approvals must be re-sent after `/clear` or `/resume`
* Changed worktree creation to refuse checkouts whose `.git` folders are links or hold hard links, such as git-new-workdir layouts and `cp -al` copies; use a plain clone
* Changed what Claude is told after safeguards stop a forked skill or a workflow agent: retry with a narrower prompt or tell you, instead of doing the work itself
* Changed browser tool calls (Claude in Chrome, the desktop browser pane) to refuse some escaped or JSON-text inputs and tell Claude how to respell them
* Changed workflows so that a prompt an app marks as not typed no longer reaches their agents as your request
* Changed computer use on macOS to refuse key chords that hold Space with Control or Option, and more system shortcuts that need your grant
* Changed first-run setup in Terminal.app to name the "Use Option as Meta key" setting, what Option stops typing, and how to undo it before you agree
* Changed the maximum of `CLAUDE_CODE_OVERLOADED_RETRY_MAX_DELAY_MS` from 64000 to 300000
* Changed workflows in the desktop app's Code tab to pause at a usage limit and continue after it resets
* Changed the spend limit and 1M context errors, and `/usage-credits`, in cloud sessions and under Remote Control: they no longer give a web address
* Changed which MCP servers are reported by name in OpenTelemetry exports to follow the current connector directory
* Changed `/logout` in a background session, which had no effect: it now signs out every session on the computer, deletes stored MCP logins and plugin secrets, and ends the session, as in a terminal
* macOS: Changed the Bash sandbox so `lsof` and similar tools may show less about processes a command did not start
* Changed cloud scheduled tasks: a `PostToolUse` hook from your own settings can no longer replace the plan in `ExitPlanMode`'s result
* Changed `CLAUDE_AUTOCOMPACT_PCT_OVERRIDE` in Anthropic-hosted cloud sessions to stop applying to auto-memory extraction and, in some sessions, to `/btw`; the main conversation still follows it
* Removed the `subagentStatusLine` setting: subagent rows always use the default look, and settings files that still hold the key load as before
* Deprecated a plugin's `agent` setting: it still applies, and now warns at startup, in `claude plugin list` and in `claude plugin validate`
* \[VSCode] Changed opening a Claude Code on the web session in a folder where Claude Code's sandbox is on: the extension no longer switches to the session's branch for you, and the dialog says why

**21 improvements**

* Improved sign-in errors in `/login` and `claude setup-token` for a rejected, unreachable or timed-out request: they now say what happened and what to check
* Improved Bash permission checks so the same command more reliably gets the same answer on a slow or busy machine
* Improved Bash permission checks: some commands that could run differently from how they were checked now ask for permission
* Improved `/mcp` to show how many of a server's tools were left out because the API would reject their input schema, and why
* Improved the "Not now" choice when Claude Code asks to turn on the mods it writes in a session: it now says when they load
* Improved the error for an MCP tool call whose connector ID is mistyped by a character or two: for a server that the host application registered, it now names the tool to call
* Improved Claude Desktop and cloud sessions for claude.ai accounts with more than 2,000 plugins turned on: a shorter wait at startup, and Claude can now say why plugins are missing
* Improved memory use with many subagents: a finished subagent's transcript is freed sooner instead of staying in memory while later subagents run
* Improved installing with the install script: the latest version is no longer downloaded twice
* Improved WebFetch speed and memory use on deeply nested pages
* Improved the `cleanupPeriodDays` cleanup to count folders it can't read as errors
* Improved the Claude apps gateway's `/v1/models` to state `max_input_tokens` for models whose context window is certain on every upstream
* Improved `ToolSearch` to say when a tool Claude searched for by its short name is already available, instead of only reporting no match
* Improved start-up on Linux when `/home` is an autofs map: Claude Code no longer looks up files in `/home` itself. Set `CLAUDE_CODE_AUTOMOUNT_ROOTS` for a map root deeper than one folder below `/`
* Improved the Fable limit message in `-p`, SDK, IDE and cloud sessions: it now says when the limit resets, along with how to continue
* \[VSCode] Improved sign-in errors behind TLS-inspecting proxies: a certificate failure now says what to do, as the terminal does
* \[Claude Code on the web] Improved the message when a file fails to upload to a cloud or Remote Control session: it now gives the reason, such as too many pages, a password or a time-out
* \[Claude Code on the web] Improved adding a repository Claude can't access to a cloud session: a short message and a Reconnect GitHub button replace the long error
* \[Claude Code on the web] Improved the message when some network secrets can't be added to a new cloud environment: it lists each host, says why where it can, and stays until you dismiss it
* \[Claude Code on the web] Improved the new-session repository picker when GitHub single sign-on hides organizations: it now says so even with other repositories listed, and links to reconnect GitHub
* \[Claude Code on the web] Improved the Git providers page when your GitHub sign-in has expired: it now asks you to reconnect instead of silently hiding organizations you can link

**195 bug fixes**

* Fixed running `/compact` again, or after a command such as `/context`, summarizing away a message that Claude had not answered yet
* Fixed a resumed session joining your next message to an old interrupted message that was not resumed
* Fixed a memory spike at the next prompt after Claude changed a very large file
* Fixed a setting saved in a running session undoing a hand edit made to `settings.json` moments earlier; a settings file you delete during a session now stays deleted
* Fixed `claude plugin` commands and `claude mcp list` signing you out of a Console profile when they ended while the token was being renewed
* Fixed Edit and Bash running out of memory on certain `/proc` files, and Edit hanging or running out of memory on devices and named pipes
* Fixed Claude Code failing to start, or to clear stored credentials at sign-out, when saving its configuration file failed with "Out of memory"
* Fixed requests sent without streaming failing on errors that streamed requests recover from, such as a rejected image, thinking block or beta header
* Fixed `ExitWorktree`, the worktree exit dialog and `/resume` leaving the session in the wrong folder when the folder the shell was in before entering the worktree had been deleted
* Fixed accents and other combining marks sometimes landing left of the text, leaving stale copies on screen, or silently disappearing when text wraps
* Fixed the last key of a key chord, such as Enter in ctrl+x enter, acting on a dialog's text field when the chord's own action isn't available there
* Fixed `ps` processes piling up when the process listing Claude Code runs before stopping a command takes too long
* Fixed subagent transcripts and large tool results being saved apart from the session's transcript after entering a worktree created by a `WorktreeCreate` hook or belonging to a nested repository
* Fixed a session on a named Anthropic profile moving to another sign-in when `/fork`, the Left arrow or `--bg` continued it in the background; reopen any session that was open during the update
* Fixed a background session sending a conversation under another sign-in when its named Anthropic profile is missing, changed or overridden; it now stops and says so
* Fixed a session on an API key, auth token or workload identity from its shell (not a setup token) moving to another sign-in in the background; it now stops and says so
* Fixed MCP tool calls ending in the sign-in server's error, such as `TOKEN_EXPIRED`, instead of asking you to sign in again
* Fixed an expired claude.ai login showing "Credit balance too low" when a saved Console key or `ant auth login` profile without credit was used instead
* Fixed a session on a named Anthropic profile being handed to an older background service that could not keep its sign-in; it now says to restart the service
* Fixed a background session's sign-in leaving the previous account's login or other credentials in place; it now clears them for every session on the computer, and a refused sign-in can leave no login
* Fixed background sessions moving between a profile and the stored login when an update restarted them
* Fixed sessions opened before a sign-in keeping signed-out feature flags after the sign-in
* Fixed sessions that kept failing after a Claude apps gateway sign-in expired: once you sign in again with `/login` in another terminal, they carry on at the next message
* Fixed the billing notice naming your `ant auth login` organization when a custom `X-Api-Key` header is set
* macOS: Fixed "Not logged in · Please run /login" coming back right after a successful `/login` or a token refresh when the keychain was slow to answer
* Fixed turns failing in Claude Desktop when an organization's gateway answers an expired token with 403: Claude Code now asks Desktop for a fresh token and retries
* Fixed the error shown when Amazon Bedrock refuses your account a model: it no longer says to refresh your AWS credentials, it says to enable the model
* Fixed the `awsAuthRefresh` or `gcpAuthRefresh` command sometimes running twice for one request when three or more sessions needed a fresh sign-in at once
* Fixed the `claude -p` warning about an ended claude.ai login to say that `claude auth logout` also removes saved MCP server logins and plugin secrets
* Fixed Bash permission prompts offering "don't ask again" for commands that write to sensitive paths such as `.git` or `.claude`, where the saved rule did not stop the next prompt
* Fixed a case where some `lsof` commands ran without a permission prompt
* Fixed Bash commands that write a file with `cat > file <<EOF` being shown as "Read 1 file"
* Fixed a case where Bash permission checks judged an `rm` from the wrong folder and skipped the dangerous-removal prompt under bypass permissions or a Bash allow rule
* Fixed `--permission-mode auto` or a settings `defaultMode: auto` starting in a mode that could allow more when auto mode was unavailable. It now starts in Manual mode, which asks first
* Fixed plan files sometimes being written outside the project when `plansDirectory` is set; a write that can't be shown to stay inside the project is now refused
* Fixed a permission prompt when Claude read the output of its own background command or agent after entering a worktree
* Fixed a case where Bash permission checks missed part of a command
* Fixed a case where the Bash sandbox could switch off during a session
* Fixed Bash allow rules with an attached wildcard, such as `Bash(ls*)`, skipping the permission prompt in some cases; a rule that names a variable, such as `Bash(NODE_ENV*)`, now asks
* Fixed auto mode running behind a gateway at `ANTHROPIC_BASE_URL` on a model whose gateway name contains "haiku"; such a model, other than `claude-haiku-5-5`, is now refused, as Haiku 4.5 is
* Fixed Bash deny and ask rules missing some commands run through `sudo`, `env` and similar wrappers
* Fixed Bash allow rules written with combined `sudo` flags skipping the permission prompt in some cases
* Fixed `sandbox.excludedCommands` letting a command that it does not name run outside the sandbox in some cases
* Fixed a case where the Write and Edit tools could write to a path covered by a `Read` deny rule
* Fixed a case where a Bash command ran without a permission prompt for zsh users with certain non-default shell options set
* Fixed the Bash sandbox not fully protecting Claude Code's own config on installs still using the legacy config file
* Fixed a permission prompt from a mod's `tool.check` hook naming every plugin hooked on the tool instead of the one that asked
* Fixed sandboxed commands being able to read Claude Code's file checkpoint copies under the config directory
* Fixed a rewind sometimes changing your permission mode
* Fixed project settings sometimes being read through a symbolic link that leads to a different folder than the one Claude Code checked
* Fixed HTTP hooks failing with HTTP 500 on Linux when `CLAUDE_CODE_SUBPROCESS_ENV_SCRUB` is set and `sandbox.enabled` is off
* Fixed `claude -p` and the Agent SDK running Bash unsandboxed when `--settings` or SDK settings that turn the sandbox on fail validation; Claude Code now stops at start-up and names the invalid setting
* Fixed `/export` silently stopping early after a long run of calls to an MCP tool that is no longer loaded
* Fixed earlier MCP tool calls missing from a resumed conversation, and lines repeating in scrollback, when the server connects late
* Fixed `claude mcp add --help` splitting long example commands across lines in narrow terminals and pipes, so a pasted example ran without its header
* Fixed plugins with `defaultEnabled: false` staying off in a claude.ai chat's cloud session after you turn them on in claude.ai
* Fixed `/fast on` and `/fast off` on Vertex not asking a plugin's `config.set` hook, as the `/fast` menu does
* Fixed documents created through the Claude Docs connector not opening in your browser when you work in a terminal
* Fixed the misleading "not cached" error for a plugin only a repository's settings enable: it now says it isn't installed, gives the install command, and shows in text and stream-json `-p` runs
* Fixed mods being able to reword Claude Code's own confirmation questions
* Fixed a mod's hot reload sometimes ignoring a file created just after a failed reload
* Fixed marketplaces named `npm`, `pip`, `uv`, `cargo`, `github` or `gh` being refused as reserved names
* Fixed a stopped MCP call, or a stopped shell command in fullscreen, reading as "Called" or "Ran" in a collapsed tool group: it now says no result was recorded and shows its input
* Fixed load errors of plugins enabled by managed settings going only to the debug log in SDK and Desktop sessions: `init.plugin_errors` now lists them
* Fixed plugin installs hiding what a plugin's install command wrote to stderr when that command succeeded, such as a note that the plugin has no skills yet
* Fixed one malformed entry in a plugin marketplace's `renames` map making Claude Code ignore the marketplace's other renames
* Fixed `claude --bg --safe-mode` sessions stopping at startup to ask about project MCP servers that safe mode never starts
* Fixed MCP link prompts offering Accept for non-http links without saying the link wouldn't open
* Fixed `/mcp` and `/plugins` opening an MCP server's page with the cursor on "Disable" when the server needs authentication but still holds its sign-in; the page now offers "Reconnect" and opens on it
* Fixed plugins with a version list in `enabledPlugins` staying off with no message: `/plugin` and `claude plugin list` now say why
* Fixed plugins and marketplaces failing to install on Windows when the path of a cloned file reaches 260 characters
* Fixed a Stop pressed right after sending a message showing as an error in remote and SDK sessions while a `UserPromptSubmit` or plugin prompt hook was still running
* Fixed an MCP server staying disconnected with no tools after an Agent SDK app or `claude -p` caller removed and re-added it, when a tool call had tried to reach it in between
* Fixed text-output `claude -p` runs printing nothing to stderr when a `--plugin-dir` mod's hook hangs or crashes the hooks worker
* Fixed SDK sessions giving an MCP server named by `--allowedTools` or an `mcp_tool` hook less than 2s before the first turn when settings lowered `CLAUDE_CODE_MCP_STARTUP_WAIT_MS` after start-up
* Fixed headless sessions ending when an SDK host sent a null entry in an MCP server's tools list
* Fixed WebFetch dropping empty table cells and shifting later values a column left
* Fixed temporary files of a session that had changed directory being left behind when the session expired under `cleanupPeriodDays`
* Fixed managed settings (`managed-settings.json`, `managed-settings.d`) sometimes being missed at start-up while another program was rewriting the file: start-up now reads such a file a second time
* Fixed `.claude/settings.local.json` not being ignored globally when the folder became a git repository later, or on a new machine
* Fixed `/diff` waiting for Claude to finish before closing the diff panel in fullscreen
* Fixed `/memory` showing wrong or roundabout paths for folders whose names start with the working directory's or home folder's name, and losing slashes in the file path on Windows
* Fixed a broken emoji character in a tool call's parameter name being resent with later requests, which strict JSON parsers reject
* Fixed a collapsed tool call looking as if it ran after you rejected it with a reason: it now shows "Not run · rejected"
* Fixed a case where part of a saved session could be lost on NFS or FUSE file systems when Claude Code discarded a reply
* Fixed WebFetch not rechecking organization policy and `CLAUDE_CODE_DISABLE_WEB_FETCH` at each call
* Fixed file titles, app names and session names in @-mentions from claude.ai and the desktop app sometimes being treated as text you typed
* Fixed a multi-row status line being pushed off screen by a long prompt in the fullscreen renderer
* Fixed a case where certificate errors behind a TLS-inspecting proxy persisted when the proxy itself is reached over `https://`
* Fixed Pro and Max accounts being offered feedback drafts that their organization would refuse
* Fixed Claude in Chrome's policy message telling people to contact their admin when no admin setting can turn it on
* Fixed the artifact preview sometimes opening a different artifact than the one Claude just published
* Fixed certificate name-constraint errors being retried for minutes; they now fail at once with a message that says what to fix
* Fixed `claude --teleport` opening an empty session when the server could not find the session's history, and `claude -p --teleport` exiting without an error when the resume failed
* Fixed a misspelled keybinding modifier, such as `ctl+k`, binding the bare key; the binding is now ignored
* Fixed `/btw` answers and recaps sometimes including earlier replies from the conversation
* Fixed start-up requests switching from an organization's managed proxy and CA settings to user-set ones when a read of the managed settings file failed
* Fixed Claude giving a wrong reason when a new message interrupted a file it was sending you
* Fixed `CLAUDE_CODE_RESUME_INTERRUPTED_TURN` re-running a turn that a hook's `continue: false` had stopped
* Fixed Claude being told that automatic model switching is off when safeguards stopped a subagent whose model had no other model to switch to
* Fixed the changed-files list of remote sessions leaving out files added with `git add -N` before the first commit
* Fixed some Claude in Chrome tool calls, such as `browser_batch`, not showing the tool's name in the fullscreen transcript (ctrl+o) or in a subagent's progress
* Fixed subagent progress summaries skipping an update when the reply took between 10 and 20 seconds
* Fixed `claude doctor` and `/status` saying a linked managed settings file is still read when it could not be read
* Fixed an interactive `--chrome` session giving no reason for starting without Claude in Chrome when your organization's policy turns it off: a line now says so
* Fixed the `/rewind` list on network paths and hung folders: it named every tracked file as changed, was slow to show labels, and showed none at all when a file read never returned
* Fixed `--debug` and `--debug-file` replacing a file named `latest` in the debug log's folder
* Fixed a timed-out feedback send being reported as too large; it now says the request timed out
* Fixed screen reader mode cutting off an announcement when the system clock moved forward while it was being read
* Fixed screen reader mode dropping dictated or pasted text, and emoji, typed into an answer to a question or permission prompt
* Fixed the name label under permission and plan dialogs hiding part of some agent names
* Fixed a case where pressing Ctrl+C just as `claude update` finished removed the `claude` command
* Fixed the fullscreen header naming the session's effort level for a viewed subagent on a different model, which that subagent doesn't use
* Fixed the model picker and `/model` showing a picked effort level that `CLAUDE_CODE_EFFORT_LEVEL` overrides
* Fixed the tip after a slow worktree creation suggesting a `sparsePaths` list without `.claude`, which left worktrees without your project settings and rules
* Fixed the newest model's highlight missing from the `/model` picker
* Fixed `/upgrade` and Ctrl+clicked links in fullscreen failing silently when no browser can open: the address is now shown
* Fixed the Claude apps gateway's JSON logs escaping newlines and other control characters in a message twice
* Fixed terminal control sequences in a subagent's message taking effect instead of showing as plain text when the message is expanded
* Fixed Claude in Chrome setup saying `/chrome` finishes the connection; it now tells you to restart with `claude --chrome`
* Fixed the Option-key hint appearing while typing ø or π inside words on Danish, Norwegian, Faroese and Greek keyboard layouts
* Fixed a Claude Desktop session getting stuck as busy after another of your sessions sent it the same message twice or many messages at once
* Fixed long tool results staying on disk after a session run with `--no-session-persistence`; they are now removed on normal exit, Ctrl+C or SIGTERM
* Fixed `PreCompact`, `PostCompact` and post-compaction `SessionStart` hooks not receiving `agent_id` and `agent_type` when a subagent compacts
* Fixed `CLAUDE_CODE_TRANSCRIPT_LOCAL_GC` dropping messages from the saved transcript when another process rewrote the file while it was being trimmed
* Fixed the "Now using usage credits" notice repeating or not showing past the weekly Fable limit when Claude Code made a quick side request on a smaller model, such as naming the session
* Fixed Fable's weekly limit showing no reset time and no options menu in the terminal
* Fixed a wait chosen in the usage limit menu silently moving to a later reset when its request was refused; the menu now opens
* Fixed the spend limit menu offering a lower limit when your current limit couldn't be loaded
* Fixed `/usage` hiding limit bars for setup tokens and `CLAUDE_CODE_OAUTH_TOKEN`: it keeps the session and weekly bars and says why the rest are missing
* Fixed `/usage` showing a whole-session percentage beside a subagent type's name, and saying sessions ran 8 hours when it only counts hours with requests
* Remote Control: Fixed sessions showing as disconnected for a minute or more after a network change such as switching Wi-Fi or reconnecting a VPN
* Fixed Remote Control showing nothing while Claude Code asks whether to use usage credits: the question now also shows in the Claude app
* Fixed Remote Control showing a session as running while it waited on a permission prompt that can only be answered in the terminal
* Remote Control: Fixed `claude remote-control` reconnecting as a new computer when restarted in the same folder more than 4 hours after it stopped; it now keeps its identity for up to 30 days
* Remote Control: Fixed sessions left running at shutdown, and finished sessions holding their slot, when the disk stops responding
* Remote Control: Fixed other devices and phone notifications not showing what Claude is asking permission for when `DISABLE_TELEMETRY` or `DO_NOT_TRACK` is set
* Remote Control: Fixed the host exiting, or stopping reading a session's output, in verbose or debug mode when a tool call's `command` was a number, boolean or object
* Remote Control: Fixed a host that could stall after sessions failed to start in folders on a filesystem that had stopped responding
* Remote Control: Fixed sessions from the desktop app showing as idle on your phone while background subagents were still running
* Fixed the Agent SDK's `managedSettings` ignoring the Remote Control, agent view, Workflows and Artifact off switches
* Fixed OpenTelemetry export failing silently when an `otlp` exporter had an endpoint but no `OTEL_EXPORTER_OTLP_PROTOCOL`: it now defaults to `http/protobuf`
* Fixed OpenTelemetry export to the default `localhost:4318` endpoint going through a configured proxy
* Fixed one malformed `OTEL_RESOURCE_ATTRIBUTES` entry dropping all of that variable's attributes from the OpenTelemetry resource; the others are now kept, and `/status` names the one left off
* Fixed OpenTelemetry `user_prompt` events and interaction spans recording a background agent's reply when `OTEL_LOG_ASSISTANT_RESPONSES=0`
* Fixed OpenTelemetry exports failing when a proxy took over 10 seconds to reach the collector; it now has 25 seconds, also the most that `OTEL_EXPORTER_OTLP_TIMEOUT` can allow (previously 30)
* Fixed OpenTelemetry `agent.name` showing a user-defined subagent's name instead of `custom` when an official plugin's skill launched it
* Fixed `claude agents` showing a status from an earlier turn after a session resumes
* Fixed read-only git commands needing approval, or being refused under `claude -p`, when `CLAUDE_CODE_SUBPROCESS_ENV_SCRUB` is set on Linux
* Fixed `claude agents` losing a typed prompt: Esc now needs a second press to clear it, and ctrl+y restores it
* Fixed the move-to-background key doing nothing in `claude attach` and `claude agents` sessions; to detach with Ctrl+B d, press d within 800 ms of Ctrl+B
* Fixed background sessions ignoring a `DISABLE_ERROR_REPORTING` set only in your shell when the background service started without it
* Fixed false "needs input" notifications in `claude agents` after replying to a blocked session, and repeated ones after a background turn ended with no text and only basic tools such as Bash or Read
* Fixed `claude -p` silently using another model in text output when settings block the requested one; it now warns on stderr
* Fixed `claude -p` printing notes about `deniedModels` and `availableModels` entries on every run; `/status` and `claude doctor` still list them
* Windows: Fixed some file-reading Bash commands running without a permission prompt when given a wildcard or a list of files
* Windows: Fixed Claude Code running a `.cmd` or `.bat` wrapper found beside a program's `.exe` in the same PATH folder (a `git.cmd` next to `git.exe`, say); it now runs the `.exe`, as `cmd.exe` would
* Windows: Fixed shell commands failing with "Working directory was deleted" on drives where a folder's real path can't be resolved
* Fixed a cloud session's history becoming unreadable if its machine stopped just after the history was rewritten
* Fixed scheduled tasks from an ended session sometimes not running after another session in the same folder used `/clear`, `/resume` or `/branch`
* Fixed an approved plan being answered with "You are not in plan mode" when the approval arrived after the session's process had restarted, in cloud, self-hosted runner and SDK sessions
* Cloud sessions: Fixed an answer to Claude's question being lost after a restart in a long conversation
* Fixed a message dropping out of a cloud session's conversation when the session restarted before Claude replied
* Cloud sessions: Fixed Claude saying an attached image is missing when the message names its file
* Fixed a resumed cloud session making a model call nobody asked for when files arrived right after a chat's first reply
* Fixed streamed replies in cloud sessions missing text from the middle when the session's container shut down partway through a reply
* Fixed skill files sent from Cowork cloud sessions sometimes failing to upload on the first try
* \[VSCode] Fixed a response that was discarded because its tool call could not be parsed still showing after Claude retried
* \[VSCode] Fixed a queued message missing from a conversation or fork when it directly followed a compaction summary
* \[VSCode] Fixed the "Buy usage credits on claude.ai" button counting as agreement to pay for Fable while usage credits were off
* \[VSCode] Fixed the "extensions want to relaunch the terminal" warning coming back on open terminals after every window reload or restart
* \[VSCode] Fixed "Couldn't load this conversation's saved history" appearing in a new chat whose Claude process had restarted before the first prompt
* \[VSCode] Fixed the sign-in screen showing the login choices again after a pasted code; it now shows "Signing in…" until the sign-in finishes
* \[VSCode] Fixed the "You've hit your Fable limit" line staying in the VS Code and JetBrains panels after you pick another model
* \[VSCode] Fixed the Fable usage warning in the VS Code and JetBrains panels naming usage credits when they're off or used up
* \[VSCode] Fixed the diff tab not opening for multi-line edits on files with CRLF line endings
* \[VSCode] Fixed dictation continuing to record after switching sessions
* \[Claude Code on the web] Fixed self-hosted sessions staying on "Starting Claude Code" after it had started, when you reopened a paused session without sending a message
* \[Claude Code on the web] Fixed a paused session in a self-hosted environment sometimes still showing "Sending" and a Stop button under the "Session paused" banner
* \[Claude Code on the web] Fixed pull request updates from GitHub Enterprise Server linking to github.com in cloud sessions; new updates link to your own server
* \[Claude Code on the web] Fixed very large GitHub Actions job logs and run log archives failing to download or being cut off in cloud sessions
* \[Claude Code on the web] Fixed new cloud sessions started from the iOS app with a repository not getting a branch of their own
* \[Claude Code on the web] Fixed an open cloud or Remote Control session's page staying "Disconnected" after a few minutes of failed connections; it now tries to reconnect by itself
* \[Claude Code on the web] Fixed Try again on an open cloud or Remote Control session's "Connection lost" card sending "Try again" as your message; it now tries to reconnect instead
* \[Claude Code on the web] Fixed the Stop button disappearing from a cloud session five minutes into a reply that had shown nothing yet while Claude was still working
* \[Claude Code on the web] Fixed an approval prompt sometimes disappearing from a tab left open after a self-hosted runner released the session while it waited for your answer
* \[Claude Code on the web] Fixed removing a repository from a scheduled task silently moving its GitHub trigger to another repository; Save now waits until you pick one
* \[Claude Code on the web] Fixed git clones and fetches that take longer than ten minutes in a cloud session sometimes being cut off at the very end
* \[Remote Control] Fixed your own session saying its environment was deleted when you deleted nothing; it now says your computer is no longer connected
* \[Remote Control] Fixed some sessions still showing as running in the session list after the computer disconnected before Claude started; they now show an error mark or as idle
* \[Claude Tag] Fixed scheduled tasks in a Slack channel moved between Enterprise Grid workspaces failing to use Slack until someone posted there
* \[Claude Tag] Fixed the Approve and post card in a DM with Claude appearing for private or Slack Connect channels, where Claude can't post; Claude now gets the reason and shows no card
* \[Claude Tag] Fixed Remove connector in Claude Tag admin settings being refused when access bundles also held its credentials; it now removes those set on the connector and leaves the bundles' own
* \[Claude Tag] Fixed the Channels tab in Claude Tag admin settings splitting a workspace from its channels across pages; channels now appear right under their workspace
* \[Claude Tag] Fixed the Set for Claude Tag link on the Cloud environments admin page not leading to the environment setting; it now opens the Slack page's Advanced tab, where you set it

**2.1.322**

November 10, 2026

* Added fast mode on Vertex in the global, us and eu regions, falling back to standard speed if Vertex refuses it

**2.1.321**

November 9, 2026

**Added**

* Added Claude Fable 5.2 (`claude-fable-5-2`), now the default Fable model — 1M context, $8/$40 per Mtok with \$0.20/Mtok cache reads
* Added `--settings <file>` to `claude remote-control`, which applies a settings file to every session it starts; if the file changes, no new session starts until you restart `claude remote-control`
* \[VSCode] Added a warning above the prompt box when both an auth token and an API key are set, matching the terminal's startup warning

**Changed**

* Updated the session-feedback message and the `allowedProviders` setting description to name Ultra alongside Pro and Max, and the `forceLoginMethod` description to cover every paid Claude plan
* Updated the bundled dataviz skill to suggest a list of meters, one row per item, for several ratios that each have their own limit
* Updated the "Upgrade to Max" options to say "Upgrade to Max or Ultra"
* Changed mods Claude writes to turn on without asking in auto and bypass modes, even with managed `allowUnsandboxedCommands: false` or `allowManagedDomainsOnly`, and not to load in `dontAsk` mode
* Changed mods' own tool calls (`$.tool.call`, `$.mcp.call`) to raise no permission prompt, even under your own ask rules or in `dontAsk` and `-p` runs; deny rules and organization policy still apply
* Changed saved Fable 5.1 model picks to move to `fable`: on Pro and Max plans at once, on Team and Enterprise plans once your organization allows it; use `/model claude-fable-5-1` to switch back
* Changed the fast mode labels in `/fast`, `/config` and `/model` to name your current model when it supports fast mode, and removed "(Opus only)" from the VS Code row
* Changed nested skill loading: `.claude/skills` folders inside `~/.claude/plugins` no longer load when Claude works on files there
* Self-hosted runner: Changed an on-demand runner that the server refuses because it is not needed (session ended or paused, work order superseded) to exit 0 instead of 1
* Windows: Changed how Claude Code finds programs it starts itself, such as git, to skip relative and UNC PATH entries and links onto a network share, and to pick up PATH changes from settings
* Changed OpenTelemetry hook events in non-interactive sessions to leave two built-in hooks out of `num_hooks` and `num_success` after Bash and PowerShell calls
* Changed the number of messages a Claude Desktop Code tab session can send to your other sessions before it waits for you to type again from 10 to 20
* Changed `AskUserQuestion` in `claude -p` and SDK sessions to deny a host's permission answer that sets the undocumented `afkTimeoutMs` input field
* Changed managed `extraKnownMarketplaces`: a declared name can't be added from another source, an entry from elsewhere is hidden, and plugins the declared marketplace lists are reinstalled from it
* Changed Claude in Chrome tools that an app running Claude Code provides, such as the Claude desktop app's Code tab, to follow your organization's Claude in Chrome policy
* Changed `policy_mode: layered` in the Claude apps gateway: managed MCP servers now add up over every matching policy, `match: {}` included, so a gateway already on it serves more after the upgrade
* Gateway: Changed Bedrock, Vertex and Foundry upstreams to ignore the `ANTHROPIC_*_BASE_URL` variables in the gateway's environment. Set `base_url` on the upstream to use another endpoint
* Changed headless sessions to reload mods in `.claude/skills` when their files change; set `CLAUDE_CODE_PLUGIN_DIR_WATCH=0` to turn this off
* Changed the Cyber Verification Program sentence on a cyber safeguard block to use the same words as claude.ai
* Changed Cowork cloud sessions: a PostToolUse hook can no longer replace the answer to AskUserQuestion or the plan in ExitPlanMode's result; Claude reads the originals
* Changed `cp` and `mv` spelled by a path, such as `/bin/cp`, to get the same path checks as `cp` and `mv`
* Changed background command notifications and TaskStop results to show Claude only the start and end of a command over 1,000 characters, which saves context
* Changed artifact design guidance to treat Inter and Space Grotesk as good default typefaces
* Changed the account email check to refuse only a shell command that holds your email and names a User-Agent, without asking, so other commands and scheduled runs no longer stop at its prompt
* Changed Remote Control sessions to keep the folder they were started in: a connected client can no longer move a session to another folder
* Changed managed `extraKnownMarketplaces` take-overs from an undeclared source: saved data is set aside for `cleanupPeriodDays`, and options and secrets until `claude plugin restore-set-aside`

**15 improvements**

* Improved the `/model` picker: "More models" is now an unnumbered row below every other, and older models open under it without renumbering the rest
* Gateway: Improved spend limits on a busy replica, which now skips fewer checks and records spend sooner
* Improved the Claude apps gateway's sign-in limit messages in Claude Code and on the `/device` page: they no longer name gateway settings, which the gateway's own log still names
* Improved `claude install` and the install scripts: they finish 2 to 4 seconds sooner
* Improved how soon a Remote Control session whose process crashed can pick up a new message
* Windows: Improved startup and first-command time by finding programs on PATH without starting a helper process
* Improved auto mode in headless sessions, the desktop app and VS Code: reports from background subagents that wait together are answered in one model call, as in the terminal
* Improved the agent view's row for a `claude --bg --worktree` session that couldn't set up its worktree: it now shows the error from its beginning, not an internal tag or its last 200 characters
* Improved the messages shown when an artifact is in another organization: `/login` is offered only if it's one of yours, and Claude now says where a copy may be after an account move
* Improved sessions with more images than fit in one request: Claude is told whether it has already seen a dropped image, and repeat reads of an unchanged image are limited
* Improved `claude remote-control`'s messages for an unanswered first-run question: each now says what to do next
* Improved start-up time by loading trusted TLS certificates faster
* Improved Claude apps gateway error messages to show the gateway's address without any user name or password
* Improved the Claude apps gateway's spend limit error: the reset now shows in your local time, such as "resets 4pm (America/Los_Angeles)"
* Windows: Improved startup time with a standard Git for Windows install by no longer checking which git.exe to run on every launch

**74 bug fixes**

* Fixed MCP OAuth requests sending secrets such as refresh tokens to another host when a server redirected them
* Fixed a case where a read-only Bash command ran outside the sandbox without a permission prompt
* Fixed a case where Bash permission checks judged a file write from the wrong folder and didn't prompt
* Fixed deny rules and protected-file prompts not applying to the file that a `cp` or `mv` into a directory writes
* Fixed the "Draws from usage credits" note showing after a switch to Fable on Enterprise seats whose plan includes Fable
* Fixed the fallback model sometimes declining a request or mentioning a stopped response when the first model was blocked before replying
* Fixed `claude mcp login` printing a SEP-2352 issuer warning each time you sign in again to a server that Claude Code registered with
* Fixed `NotebookEdit` deleting or overwriting a notebook's first cell when the call named no cell, on network paths (UNC shares, WSL folders, `/net` mounts)
* Fixed Edit changing the first of several matches, replacing a whole file on an empty `old_string`, or editing a notebook as text, on network paths (UNC shares, WSL folders, `/net` mounts)
* Fixed `/config` showing Manual as the default permission mode when new sessions start in auto mode; pressing Space on "Auto (default)" now saves Don't Ask, not Plan
* Windows: Fixed `FileChanged` hooks stopping for paths set through `watchPaths` after the first shell command, when the session's working directory had a lowercase drive letter
* Fixed `--plugin-dir .` and `--plugin-dir ./builtin` writing generated type files for Claude Code's built-in plugins into a `builtin` folder
* Fixed context usage estimates overcounting tool definitions when exact token counts are unavailable
* Fixed `/compact` showing twice in Remote Control on web and mobile
* Fixed plugin auto-updates and `/plugin` marketplace updates downloading a plugin again for each worktree or folder of a repository
* Fixed auto mode losing a background subagent's report that had started a turn when the conversation was compacted before Claude answered it
* Fixed project skills, commands and agents staying missing after their folder was removed and came back mid-session, such as with `git stash`, including after entering a worktree
* Fixed `claude -p` sometimes telling Claude that background commands get 30 minutes when they are stopped after 10
* Fixed `pkill`, `pgrep` and `pidwait` in cloud sessions matching the session's own parent processes
* Fixed Claude in Chrome and computer use server processes staying alive after their parent exits behind a proxy that stalls connections
* Fixed a large hook output pointing Claude to a file that held another hook's output from the same tool call
* Fixed apps that embed Claude Code getting their own PreToolUse hook's `ask` reason instead of another hook's when both asked
* Fixed a PreToolUse hook's `ask` being lost when another hook's `defer` finished first and could not be honored
* Fixed a rare crash on permission prompts and background tasks
* Fixed project skills, commands and agents disappearing from the menu in SDK and desktop sessions after Claude entered a worktree
* Fixed `/desktop` on macOS saying Claude Desktop is not installed when it is in `~/Applications`
* Fixed OpenTelemetry repository attributes (`vcs.*`) missing from Claude Desktop sessions that start on a pre-started process
* Fixed WebFetch passing "No response from model" to Claude as page content when the model reading the page returned no text; the call now fails with a clear error
* Fixed screen reader mode delaying the prompt at startup when the system clock moved back while Claude Code was starting
* Fixed a command's panel sometimes not coming back after a dialog closed, leaving no panel or prompt on screen until the next redraw
* Fixed a project's MCP server being disconnected after the first message in a Claude Desktop Code tab session when the desktop app has an MCP server or extension of the same name
* Fixed a turn ending with "API Error: EPROTO: The TLS handshake failed" when the connection broke partway through a reply; the partial reply is kept or the request is retried, as before 2.1.302
* Fixed high memory use in long sessions that repeatedly read single lines from large files
* Fixed fast mode losing replies, switching models or retrying for minutes when fast serving is rate-limited, overloaded or failing; it now tries standard speed on the same model first
* Fixed one request carrying far more background agent reports than intended after Claude was stopped while several were waiting
* Fixed messages from a Claude Desktop Code tab session to your other sessions staying paused after you typed while Claude was still working
* Fixed `claude agents` ignoring `--permission-mode`, `--dangerously-skip-permissions`, `--model`, `--effort` or `--agent` typed before `agents` when a flag such as `--verbose` was also on the line
* Fixed a case where Remote Control showed as off with "login expired" in the desktop app while its connection was still up, because the app was briefly unable to hand over a sign-in token
* Fixed a Remote Control message sent with "Queue for later" reaching Claude in the middle of the running turn
* Fixed the git status given to Claude at session start reading as clean when git status failed; it now reads as unavailable
* Fixed the git status given to Claude at session start showing the first listed file as staged when its changes were not staged
* Fixed a hang or out-of-memory crash when a connector in a cloud session lists resources with very long names
* Fixed Remote Control showing as connected after its connection closed for good while the session's history was still uploading
* Fixed screen reader mode turning off when you return to a conversation from agent view
* Fixed screen reader mode y/n questions taking as yes a stray "y" at the end of text typed as the question opened
* Fixed cloud sessions telling Claude that a host is probably not allowed when it is allowed and the network proxy could not connect to it
* Fixed an MCP server sometimes showing as connected with no tools after it was reconnected or the session's directory changed while its tools were still loading
* Fixed Bash commands sometimes running in the wrong folder when Claude sent several at once and an earlier one changed folders
* Fixed files Claude sends from cloud and Remote Control sessions failing at once when an upload gets an HTTP 507 from a proxy; the upload now gets a second try
* Fixed new messages not being saved, and `claude -p`, SDK and VS Code sessions hanging, when memory ran out while the transcript was being read
* Fixed sign-in, token refresh and logout waiting indefinitely when something on the network accepts the connection but never answers the TLS handshake
* Fixed a sent file showing under a different name in the Claude apps when its name hid text-direction or control characters; Claude now refuses to send such a file
* Fixed sub-agent progress summaries running a request to its end after the model replied with a tool call
* Fixed Bash reads such as `grep -r foo "$PWD/src"` asking for permission when the same command with the path typed out runs without asking
* Fixed Claude apps gateway refusing to start when a `desktop` setting holds a field newer than the gateway, such as a managed MCP server's `oauth.omitResource`; it now warns and serves it
* Fixed Bash commands coming back empty for zsh users whose `.zshrc` sets `KSH_OPTION_PRINT`
* macOS: Fixed "Unable to read managed policy settings" at startup when a valid MDM profile was slow to read: the read is retried once, and a timeout is now reported as a timeout
* Fixed agent view erasing another agent view's saved input text when it restarted for an update with nothing typed
* Fixed remote sessions giving no reply after a restart when a `UserPromptSubmit` hook blocked a replayed permission answer; these hooks no longer run on that replay
* Fixed `claude remote-control` accepting a `y` typed without Enter at its first-run question when the terminal's input ended
* Fixed Claude Desktop not showing spend limit warnings behind a Claude apps gateway whose policy has no `code:` rules
* Fixed fullscreen sessions with some plugins ending with an error when a tool result that had got shorter scrolled off the top of the screen
* Fixed prompt suggestions making extra API requests when the model replied with a tool call
* Fixed `PreToolUse` `mcp_tool` hooks on stdio and HTTP MCP servers being skipped when their answer was over 16 MiB; the tool call is now refused
* Fixed skill and command names holding a Bamum letter that some fonts draw as blank: they are now refused
* Fixed `claude -p` on Linux exiting 0 in silence when a full NFS export or a used-up NFS quota lost transcript lines: it now prints an error and, in text and json output, exits 1
* Fixed background agents being reported as stopped by the user, and refused a resume, when a service interrupted a cloud session and nobody pressed Stop
* Fixed NotebookEdit reporting success to hooks and telemetry when the edit failed, for example when the notebook changed while the permission prompt was open
* Fixed a blank screen or no answer at startup, and empty `claude mcp list` output, when a stored MCP sign-in record was null
* Fixed the Artifact tool telling Claude to add filters when an artifact's database collection is too large to sort; it now says to read the collection page by page and sort the results
* Fixed a restarted cloud session dropping a message with a large image when the restart came before Claude's first reply to it
* Fixed a restarted cloud session leaving a subagent's message to the main conversation unanswered
* Fixed Claude not being told when you stop or pause a running workflow, so it no longer says the workflow is still running
* \[VSCode] Fixed a plugin's permission request showing a name with hidden characters: it now reads "a plugin"

**2.1.319**

November 6, 2026

**Added**

* Added support for MCP tasks in the terminal: when an MCP server runs a tool call as a task, Claude Code moves it to the background right away and tells Claude the result when it finishes
* Added the `CLAUDE_CODE_DISABLE_MCP_TASK_BACKGROUND` environment variable to make Claude Code wait for an MCP task inside its tool call instead of moving it to the background right away
* Added `permissions.denyInsteadOfPrompting` setting: a tool call that would wait on a permission prompt is denied and the turn continues, in terminal sessions, subagents and teammates
* Added `/claude-api latency-optimize` to find where your Claude API code makes people wait and try faster settings against your eval
* Added the `CLAUDE_CODE_DISABLE_FEATURE_FLAGS` environment variable, which stops feature-flag fetching without turning off telemetry; every flag then uses its built-in default
* Added spend for today, this week and this month to `/usage` for developers behind a Claude apps gateway who have no spend limit, when the gateway runs this version or later
* Added `admin.pooled_conflict_rule` and `admin.pooled_priority_order` to the Claude apps gateway, to set which pooled group budget pays first for a developer in several groups
* Added an optional `login_notice` setting to the Claude apps gateway that shows an operator-defined message on the gateway's browser verification page and on Claude Code's sign-in screen
* Added `CLAUDE_GATEWAY_LOG_FORMAT=json` to the Claude apps gateway: operational log lines become JSON with `severity`, `time` and `message`, for log collectors that read the level from a field
* Added a Claude apps gateway boot warning for a case where another policy's `availableModels` also allows a custom model id that one policy lists by name
* Added start-up warnings to the Claude apps gateway for policies with no `desktopHome` that rely on `coworkTabEnabled: false` or `chatSessionRetentionDays`, ahead of Claude Desktop's November 10 change
* Added a warning when your claude.ai login ends and Claude Code continues on the sign-in from `ant auth login`, which bills usage to your Claude Console organization
* Added a line at startup naming the Claude Console organization that is billed in a case where Claude Code uses the sign-in from `ant auth login`
* Added an "Earlier in this session" row to `/tasks` that lists finished subagents, so you can reopen one and message it even after it leaves the list or you restart
* Added a note to `/loop` confirmations in cloud sessions that a timer stops with its container, with an offer of a loop that survives
* Gateway: Added startup warnings for upstreams that mix AWS GovCloud with other upstreams, and for base URL variables in the gateway's environment
* Gateway: Added a start-up log warning when managed settings name an Amazon Bedrock guardrail in a header, which the gateway doesn't forward, and no `bedrock` upstream sets a `guardrail`
* \[Claude Tag] Added a Claude Tag row to the Models admin page for Enterprise orgs with Claude Tag connected, linking to where its model defaults are managed

**Changed**

* Changed auto mode with telemetry or feature flags off, including behind LLM gateways: calls the server can't check are asked about or denied, with no fallback to the built-in classifier; set `CLAUDE_CODE_AUTO_MODE_SERVER=0` to keep using it (Bedrock, Vertex and Foundry are unchanged)
* Changed auto mode behind an LLM gateway: `CLAUDE_CODE_AUTO_MODE_SERVER=1` turns on the server-side check even with `CLAUDE_CODE_DISABLE_EXPERIMENTAL_BETAS` set; if managed settings set the latter, they must set the `1` too
* Changed MCP tasks to work in the terminal without feature-flag fetching (Bedrock, Vertex, Foundry, LLM gateways, `DISABLE_TELEMETRY`); set `CLAUDE_CODE_DISABLE_MCP_TASKS=1` to turn them off
* Changed auto mode so that a project's settings files or a plugin can no longer switch its server-side check back on once you have switched it off outside the project
* Changed Monitor's WebSocket watch to follow a rule on every Bash command: a deny refuses it, and under an ask rule an allow on Monitor, bypass mode or auto mode no longer skips the prompt
* Changed `CLAUDE_CODE_PROXY_RESOLVES_HOSTS` so that settings files can no longer set it where the host manages the network; set it in the process environment
* Changed a session's exact Bash or PowerShell ask rule to be refused, not asked about, when a broader deny rule covers the command
* Changed the Bash tool to ask for permission before running `which` with flags outside a lookup/display set
* Changed `--add-dir` directories to contribute `extraKnownMarketplaces`, and in interactive sessions `enabledPlugins`, only once that directory's own trust dialog has been accepted
* Changed nested skill loading: with the Bash sandbox on, skills in `.claude/skills` folders below the starting folder load only if you start Claude Code there or `/cd` there
* Changed self-paced `/loop` to end when a turn finishes without rescheduling, instead of scheduling a fallback wakeup; set `CLAUDE_CODE_LOOP_KEEPALIVE=1` to keep the old behavior
* Changed PostToolUse hooks to run, with up to 10 seconds to finish, on tool calls that finish after a new message interrupts the turn
* Changed what Claude is told after safeguards stop a subagent: retry with a narrower prompt or tell you, instead of doing the work itself
* Changed cloud sessions to drop session-scoped allow rules at a move to a new worker when their deny and ask rules can't all be kept, so you may be asked again
* Changed the automatic certificate repair behind a TLS-inspecting proxy: it no longer runs when `ALL_PROXY` is the only proxy variable set. Set `HTTPS_PROXY` to the proxy's http\:// URL instead
* Changed artifact database saves of rows others may have written: each file gets a hidden marker file, and existing files without one, earlier versions' exports among them, are left alone and reported
* Updated `/claude-api managed-agents-onboard` templates to match the Claude Console: removed Performance tuner, renamed two, and turned off web search and fetch in five whose prompts don't use them
* Removed `shortcuts_list` and `shortcuts_execute`, which listed and started shortcuts saved in the extension, from Claude Code's built-in Claude in Chrome tools
* Self-hosted runner: Changed `CLAUDE_RUNNER_CHECKOUT_PATH` so that each repository in a session gets its own folder: a folder name already taken in the session gets `-2`, `-3`, … at the end
* Self-hosted runner: Removed the end-of-session upload of a session's debug log; a failed session's log stays on the runner host unless `--remove-session-state` is set
* \[VSCode] Changed links in Claude's replies that point at Claude sign-in, connector or API addresses to show as text with the address, instead of opening in the browser
* \[Code Review] Changed unlinking a GitHub organization to also turn off its All repositories setting in Code Review; it stays off after you relink until you turn it back on

**16 improvements**

* Improved config saves on Windows: Claude Code waits longer for a file another program has open, so a kill during a save is less likely to leave `~/.claude.json` empty
* Improved Claude in Chrome after a brief disconnect: it waits up to 6 seconds for the session's own browser to return before picking another
* Improved Claude in Chrome: `javascript_tool` results of up to 60,000 characters now stay in the conversation instead of being saved to a file
* Improved `claude purge` and the clean-up of old sessions to retry a folder that could not be fully deleted, and to report it as an error if it remains
* Improved the refusal for a path outside the working directories on macOS and Windows: when only its letter case differs from a path inside them, the message names that spelling
* Improved the contrast of faint gray secondary text, such as hints, details in `/stats`, `/model` and `/sandbox`, and rejected-action messages
* Improved the artifact database error when an update targets a document that does not exist, and when the service pauses repeated refused writes
* Improved the Claude apps gateway's warnings about a failed upstream call: each now names the upstream, not only its provider
* Improved the Claude apps gateway's spend limit error: it reads "spend limit reached · resets Dec 1", then `admin.blocked_message` if one is set
* Improved the `/model` picker: older models are now grouped under a "More models" row instead of being listed after the current ones
* Improved `/context` at the terminal so the table Claude reads stays short: each list keeps its 10 largest rows, and MCP tools that load on demand share one row per server until they're called
* Improved `/usage` in cloud sessions: it now links to Settings → Usage on claude.ai in a case where plan limits can't be shown
* \[VSCode] Improved the confirmation for removing a plugin marketplace: it now checks which of its plugins are installed at that moment
* \[VSCode] Improved the "not signed in" message behind a Claude apps gateway: it now looks like an error and has a Sign in link
* \[VSCode] Improved the chat panel's diagnostics tool for large workspaces: it leaves out files with no problems, returns compact JSON, and accepts an optional minimum severity
* \[Cloud sessions] Improved the stalled-setup warning on self-hosted environments: its link now prefers your organization's default or an environment with a live runner, and names it

**90 bug fixes**

* Fixed MCP servers on the older handshake failing to connect, or returning empty results, because Claude Code declared an extension that it only uses with newer servers
* Fixed a long-running MCP tool call on a claude.ai connector sometimes never reporting its result after `--resume`
* Fixed a session's diff failing to load on claude.ai and the mobile apps when the folder Claude Code runs in has a file or folder named `HEAD`
* Fixed `/diff` showing "Diff unavailable" when a git repository has a file or folder named `HEAD` at its top level
* Fixed the `/diff` pane opening blank in sessions where 64 or more turns edited files
* Fixed slash commands typed after a leading space, tab or newline being sent to Claude as plain text instead of running
* Fixed a request that kept failing with a 401 refreshing your login on every retry and causing 401s in your other sessions
* Fixed `/context` sending its full visual grid to Claude on every later turn; Claude now reads only the table
* Fixed `claude -p` exiting 0 in auto mode when its actions were refused because no safety check was available: text and JSON output now exit 1
* Fixed a case where Claude Code listed every project file at start on Linux for projects on a network file system (NFS, SMB, Lustre and similar)
* Fixed a case where auto mode was wrongly refused when a client sent a model change and a request for auto mode back to back
* Fixed `/status` showing "Auto mode server: Enabled" when the server-side review isn't reaching the session, for example behind an LLM gateway that drops it
* Fixed Claude-drafted feedback, surveys and `/feedback` continuing to appear after the server refused feedback for your organization
* Fixed Claude drafting feedback on third-party gateways, where it can't be sent
* Fixed auto mode refusing actions without saying why when permission rules or `autoMode` settings are very large: it now explains and, unless `autoMode` deny rules are set, asks you in the terminal
* Fixed a case where Bash deny and ask rules missed commands written with quoted words
* Fixed subagent hand-back reports showing an internal marker and provenance note when expanded outside verbose mode
* Fixed `claude -p --resume` with a prompt losing a deferred tool call when its MCP server is missing: the run now exits 1, keeps the call and refuses later input
* Fixed a case where text was dropped from informational messages sent to SDK clients
* Fixed a case where Agent SDK hosts got a generic exit-code error instead of a failed run's own error message when the disk was full
* Fixed `CLAUDE_CODE_RESUME_INTERRUPTED_TURN` re-running a turn that was interrupted in plan mode when the session resumes in another permission mode
* Fixed edits to a settings file being ignored when made within a few seconds of Claude Code writing that file
* Fixed a config file left at the legacy name hiding your setup with no warning: Claude Code now says on stderr when a home holds two config files, and which is in use
* Fixed `~/.claude.json`, settings and edited files ending up empty or cut off when the disk fills during a save in a read-only folder or to a bind-mounted file (one session saving at a time)
* Fixed Write ending the turn as a refusal when it couldn't read the file to overwrite
* Fixed background Bash commands that finish almost instantly losing their output while being reported as completed
* Fixed the Bash tool's diff of changed files missing a file that the command wrote just before it ended
* Fixed a mistyped model name, such as `opus-5-5`, telling you to update Claude Code instead of suggesting the model you meant
* Fixed a case where `NotebookEdit` changed the wrong cell when the notebook changed while a permission prompt was open
* Fixed a \~0.5s hang after pressing Enter on the `/login` success screen: the dialog now dismisses immediately and the post-login refresh runs in the background
* Fixed Ctrl+G not opening the external editor while typing an "Other" answer to a question in screen reader mode
* Fixed Monitor's WebSocket watch failing with "could not resolve" behind a proxy when `CLAUDE_CODE_PROXY_RESOLVES_HOSTS` is set and the machine has no DNS of its own
* Fixed `claude plugin eval` warnings suggesting `max: 0` for a tool that must not be called, which could never pass
* Fixed background plugin auto-update not installing a dependency added by the updated plugin version
* Fixed Cmd+click not opening links in Ghostty over tmux in sessions opened from the agents view
* Fixed a mod's hot reload in `.claude/skills` missing a file that was deleted just after it appeared, and missing its return
* Fixed `/rewind` failing with "No files were restored" when restoring code to a checkpoint from before `/branch`
* Fixed the `/claude-api` skill saying Console web settings don't apply to Managed Agents sessions, and tightened its credential and permission examples
* Fixed needless permission prompts for read-only commands wrapped in a plain `timeout DURATION`, such as `timeout 30 rg foo`
* Fixed WebFetch describing claude.ai shared-chat links as empty pages; it now says shared chats can't be read and to paste the conversation instead
* Fixed Artifact database calls being re-sent to artifacts without a database; errors now say whether republishing helps
* Fixed a case where artifact database reads that save to a folder (`out_dir`) were refused
* Fixed detailed beta tracing not presenting `CLAUDE_CODE_CLIENT_CERT` to collectors that require a client certificate
* Fixed the OpenTelemetry `claude_code.session.count` metric counting Agent SDK `prewarm()` processes that were never claimed; a pre-started process now counts once, when it is claimed
* Fixed `/clear` killing running commands of background agents, teammates and workflows that keep running, and foreground subagents of background agents and teammates
* Fixed a terminal whose Claude apps gateway sign-in had expired sending telemetry and managed-settings requests that the gateway refused and logged as `invalid_token`
* Fixed the agents view appearing to send a reply to a background session waiting on a permission prompt; the reply now stays in the box with a hint to open the session and answer
* Fixed agent view removing a draft saved by another agent view in the same directory when exiting
* Fixed a case where agent view came back with another agent view's input text after restarting itself for an update
* Fixed the agents view preview cutting off long commands, results and status lines without an ellipsis, and dropping `**`, backticks and tags from commands waiting for approval
* Fixed Claude in Chrome reporting the extension as not connected when the connection dropped mid-action; Claude now checks the page before repeating an action that may have run
* Fixed Remote Control sessions still showing "Limit reached" on other devices after a usage limit was lifted outside the session
* Fixed the file card sometimes missing in the Claude iOS app when Claude sent a single file
* Fixed self-hosted runner sessions failing with no explanation when the server keeps refusing to renew model access: the runner now retries sooner and posts a warning in the session
* Fixed `/permissions` in cloud sessions replying only that it isn't available; it now says where the session's rules live and how to change them
* Fixed cloud sessions losing session-scoped deny and ask permission rules, such as those a PermissionRequest hook adds, when the session moves to a new worker
* Fixed mod hot-reloading turning off for the session when you typed three messages instead of answering its question in a cloud session
* Fixed background tasks that keep running after `/clear` disappearing from the task list in Claude Code on the web until another task started or ended
* Fixed hidden commands appearing in the slash command menu of cloud sessions on mobile and web
* Fixed a case where `/rewind` could restore or delete a file through a directory symlink
* Fixed a case where a `sed` command could skip the permission check in accept-edits and auto mode
* Fixed a case where `CLAUDE_CODE_AUTO_MODE_SERVER=1` in managed settings was ignored behind an LLM gateway when the gateway's URL is set only there and server-managed settings can't be fetched
* Fixed a Bash permission bypass where a crafted environment prefix could hide part of a command from permission checks
* Fixed a case where deny and ask rules, hook matchers and `disallowedTools` entries written with a claude.ai connector's terminal name (`mcp__claude_ai_Slack`) were ignored in Claude Desktop (takes effect once Claude Desktop includes this version)
* Fixed a sandbox escape when creating a worktree
* Fixed self-hosted runners: `--trust-workspace false` now also stops hooks in the repository's settings files and skills from running
* Fixed a case where idle background sessions started through a shell-exported LLM gateway left the gateway after an update
* Fixed help links in `/status` and the auto mode billing notice opening only part of the address when they wrap
* Fixed a case where certificate errors behind a TLS-inspecting proxy persisted when `CLAUDE_CODE_DISABLE_NONESSENTIAL_TRAFFIC` was set. With it set, Claude Code now makes a TLS handshake with the configured API host after a certificate failure, through your http\:// proxy if one is set; it sends no API request
* Fixed `claude remote-control` exiting silently with status 0 when a first-run question gets no answer (scripts, services, batch jobs, Ctrl+C); it now says why and exits 1
* Fixed `claude remote-control` ignoring a piped `y` that has no newline after it at the first-run question; it now counts as a yes
* Fixed `/rename` reporting plain success when the new name could not be saved to the session transcript; it now warns that the new name may not last
* Fixed `${CLAUDE_PLUGIN_ROOT}` not being substituted in a plugin-provided `subagentStatusLine` command, which can now reference the plugin's own scripts
* Fixed `claude plugin update` and `/plugin` "Update now" not installing dependencies added by the new plugin version
* Fixed subagents being told after compaction to expect a completion notice for background agents they neither started nor took over
* Fixed a case where a background agent's later report was lost silently: the notification now says it was refused and how to ask for it
* Gateway: Fixed Claude Desktop offering a web search tool that always failed when every upstream is Amazon Bedrock
* Self-hosted runner: Fixed a runner started with `--use-anthropic-git-proxy` or `--configure-git` registering before a failed startup check made it exit; it now exits first
* \[VSCode] Fixed prompts over 50,000 characters being cut off silently: the prompt now stays in the chat box with a notice, and a paste over the limit is refused with a notice
* \[VSCode] Fixed a click on the survey or "Report a problem" buttons sending the unfinished prompt
* \[VSCode] Fixed cloud sessions opened from the extension's Web tab bringing back turns that `/clear`, or Retry or Edit of a typed prompt, had removed
* \[VSCode] Fixed a deleted session's file coming back when that session was renamed in the extension
* \[VSCode] Fixed Claude carrying out an unapproved plan after a window reload: a step interrupted in plan mode now stops with a notice when the session comes back in another permission mode
* \[VSCode] Fixed a possible chat panel freeze when a dropped item's path contains a very long run of "/" characters
* \[VSCode] Fixed the `claude-vscode.toggleDictation` command starting dictation in every open Claude view at once; it now acts only in the view you are using, and a second press stops it
* \[VSCode] Fixed the chat panel slowing down while a reply with many unclosed `$$` math fences, each shorter than the last, streams in
* \[Cloud sessions] Fixed scheduled tasks silently dropping a connector named memory: runs now keep it, mounted under that name plus a short suffix
* \[Cloud sessions] Fixed Send now on a waiting message in cloud sessions ending running background agents; they now keep running
* \[Claude Tag] Fixed Claude Tag setup blocking launch when the channel list couldn't fully load; admins can now launch without picking a channel
* \[Claude Tag] Fixed saving auto mode allow rules in Claude Tag admin settings overwriting another admin's changes; the save is now refused with a message

**2.1.318**

November 4, 2026

**Added**

* Added a record of your answer when Claude Code asks to turn on the mods it writes in a session
* Added `assume_role` on `mantle` upstreams of the Claude apps gateway, for a role in another AWS account and for per-developer AWS cost attribution
* Added an `effort` option to a mod's `$.model.fork`, so a quick side job can run at `low` whatever effort the session uses; the result reports the effort sent
* Added the date a stored claude.ai sign-in ends to `claude auth status` (`loginExpiresAt`) and to `claude -p` JSON results (`credential_expires_at`)
* Added a one-line stderr warning to `claude -p` text output, starting 10 days before a stored claude.ai sign-in ends
* Gateway: Added a log warning when the Google access token from a federation (`external_account`) credentials file is about to expire
* Self-hosted runner: Added `CLAUDE_RUNNER_SPAWN_REASON` to the orchestrator's spawn-runner hook environment: why Anthropic sent the request (e.g. `runner_lost`, `resumed`); unset when none was sent
* Self-hosted runner: Added a startup warning when `--release-idle-session-min` is the last argument with no value (still ignored) or has a value of only spaces (still read as `0`)
* \[Cloud sessions] Added a No repository option: a cloud session on an Anthropic-hosted environment can now start without picking a repository
* \[Cloud sessions] Added the usual Chrome names to cloud sessions, so tools other than Playwright can find the built-in Chromium through google-chrome and CHROME_PATH
* \[Cloud sessions] Added a New session button to the card shown when a cloud session's environment was deleted, where the message box is hidden

**Changed**

* Changed Claude Code to no longer install or update the IDE extension when started in an IDE terminal; use `/ide` from an outside terminal or your editor's extensions view
* Changed subagents to stop instead of switching models when "Switch models when a message is flagged" is set to "Ask each time"
* Changed background subagents to move a shell command to the background after 3 minutes on all providers, so the prompt cache doesn't expire while it runs
* Changed subagent progress summaries on Bedrock, Vertex, Foundry, or with telemetry off: on a cold prompt cache, one can now wait up to 5 minutes for the subagent's pending response
* Changed what a mod attaches at `prompt.submit` to stay in the user's turn rather than go out as a system message
* Changed `deniedMcpServers` URL entries to also block Anthropic-provided servers whose upstream URL matches, and connectors in cloud sessions and on self-hosted runners, where the session is given the connector's own URL; otherwise deny a connector by name
* Changed the `/permissions` rule details, built-in rules and delete confirmation views to use the standard dialog; pressing Ctrl+C twice there now goes back or cancels instead of quitting
* Changed `/claude-api managed-agents-onboard` to give a new agent's built-in tools, and a quickstart template's MCP tools, the `auto` permission policy ("Judge risky actions") by default, matching the Claude Console; say "run without asking" to opt out
* Removed the 2.1.288 fix that kept the model's earlier thinking when resuming a conversation started on 2.1.286 or earlier; that thinking can now be dropped
* Self-hosted runner: Changed the orchestrator's log lines: `ok session=…` now prints at every log level on stdout (was debug only, stderr) with `reason=…` after `jti=…`, and `nack session=…` ends its fields with `reason=…` after `retryable=…`; update scripts that match `retryable=true:` or `retryable=false:`
* \[Cloud sessions] Changed connector search results to tell Claude that the search covers only part of the connector directory

**15 improvements**

* Improved how `~/.claude.json`, settings files and the stored login survive saves on shared network home directories: they are less often deleted, briefly emptied or replaced by a near-empty or older copy
* Improved sessions on network file systems to look again when the configuration file is wrongly reported as missing, so fewer start without your MCP servers and trusted folders
* Improved MCP tool errors: a call made before the tool is loaded now returns its input schema
* Improved the reliability of git commits and pull request creation when the Bash tool runs macOS's built-in `/bin/bash`
* Improved "Ask your admin for more usage" in the usage limit menu to send the request in one step
* Improved how fast remote sessions reconnect after a pause or sleep
* Improved You should know toasts to say "try again" instead of "press 2", which only works in the terminal
* Improved auto-update reliability: a brief network failure while verifying a release is now retried right away instead of waiting for the next check
* Improved unattended runs (`claude -p`, SDK apps) to stop rewriting `~/.claude.json` on every run when nothing in it changed
* Gateway: Improved the log hints about `listen.trusted_proxies`: they now say to list only a proxy that adds the connecting address to `X-Forwarded-For` itself
* Gateway: Improved the warning when AWS CountTokens fails on Amazon Bedrock: it says Claude Code, not the gateway, counts after the 501, and points at IAM only when AWS denies access
* Remote Control: Improved the title a fork of a terminal fork is created with when the app doesn't set one: "Name (fork 2)"
* \[VSCode] Improved the sign-in screen to show what Claude Code printed when its sign-in status check fails
* \[Cloud sessions] Improved most Create PR failure messages in cloud and Remote Control sessions: they now give the reason or a link to GitHub instead of saying Try again
* \[Code Review] Improved the Code Review analytics page to retry once after a server or network failure, then show a Try again banner instead of empty cards

**47 bug fixes**

* Fixed `--continue` sometimes losing the earlier conversation after a malformed tool call's retries ran out (regression in 2.1.314)
* Fixed macOS sessions with many running Bash commands stalling while memory grew
* Fixed permission prompts being answered by keys typed just after sending a message, or before a slow prompt appeared
* Fixed `/logout`, `claude auth logout` and `claude mcp remove` reporting success, and changes to trust, consent or MCP settings being dropped with no word, when the config file could not be updated on a shared network home directory
* Fixed jobs exiting with `Not logged in` when another terminal or host signs in again to the same account and organization on the same home
* Fixed `claude mcp add` and `remove` writing the config without its lock: they now wait for it or exit 1, though another job's save can still replace a saved server
* Fixed `claude plugin` commands exiting before a slow token refresh was saved, which could sign you out on the next run
* Fixed `claude plugin validate` passing a custom-named marketplace file that `claude plugin marketplace add` rejects
* Fixed stdio MCP servers that exit on the version probe being re-probed on every start; a server that dies in under 3s for its own reason is also pinned to the legacy handshake for 7 days
* Fixed sessions being refused at startup by an `allowedProviders` list that another login on the same machine had stored
* Fixed idle compaction replacing a conversation with a reply that was not a summary
* Fixed the "Now using usage credits" notice reappearing about every 30 seconds while a background subagent is running
* Fixed custom slash commands that fail, or that only Claude can invoke, printing nothing in `claude -p` and SDK sessions
* Fixed `claude -p` and Agent SDK sessions reporting success when an API error cut off a reply while a mod hooked `turn.step`
* Fixed a message sent right after a model change still running after Stop in headless sessions: Stop now cancels or stops it as it would a queued message
* Fixed a deleted session transcript being re-created with its last prompt when an idle non-interactive session exited
* Fixed `claude remote-control` hosts, the background daemon and self-hosted runners failing to start new sessions (`spawn ENOENT`) after an update or version cleanup removed the binary of a still-running process
* Fixed a running Claude Code process owned by another user (for example one left by `sudo claude`) being treated as dead by version cleanup, which could delete its binary
* Fixed `/remote-control` showing a session as available after a failed connection
* Fixed `/design revoke` reporting success when the request failed with a 404
* Fixed a shell command approved after a self-hosted runner or cloud session restart running in the session's start folder, not the folder it was asked in; if that folder can't be entered, it is not run
* Fixed Claude not being told when an approved connector tool was unavailable after a cloud session restart
* Fixed cloud sessions being stopped in the middle of a turn when the service refuses uploads for several minutes
* Fixed variables a `Setup` hook writes to `CLAUDE_ENV_FILE` not reaching the Bash tool in some cloud sessions
* Fixed the iPhone app showing a cloud session's turn as finished while it kept running, after a response was cut off at a tool call or a refused image or document was removed
* Fixed a restarted session re-sending a message that failed with an API error, ahead of the newer message waiting behind it
* Fixed a restarted session dropping its interrupted turn when the restart came right after Claude read a large image or retried a tool call
* Fixed every connection failing when the `NODE_EXTRA_CA_CERTS` file is empty, not PEM, or starts with a damaged certificate: readable certificates are now used, with a warning on stderr
* Fixed workflows re-running finished agents when resumed after a usage limit
* Fixed `/mcp` in cloud sessions counting tools the model can't use; a server's row now shows how many of its tools are available
* Fixed a duplicate notification when Claude left the status field out of a PushNotification call
* Fixed the error for a too-large image in a request with more than 20 images always saying the limit was 2000px; it now shows the API's limit
* Fixed the runtime in background shell details not updating while the dialog is open
* Fixed a mod's `turn.step` hook making a stopped reply finish as a success in headless runs
* Fixed retention cleanup leaving a home that only runs `claude -p` with no `~/.claude.json` backup: it now takes a fresh backup before deleting the last good one
* Fixed the stored login being replaced by an empty file when a network home directory has no room left for data but still takes new files
* Fixed tokens from `setup-token` being refused at start on machines with `forceLoginOrgUUID`, when the token belongs to a permitted organization
* Fixed non-interactive launches replacing a `~/.claude.json` that isn't valid JSON with defaults; the start now fails, says how to restore the file, and leaves it as is (anthropics/claude-code#87551)
* Fixed an empty `~/.claude.json` with no backup being reported as corrupted; Claude Code now starts as it does when the file is missing
* Fixed the restore command printed for a damaged or missing `~/.claude.json` naming an empty or cut-off backup, or failing on a read-only file
* Fixed the sign-in failure when a stored claude.ai login reaches its time limit: it now says so, and in `claude -p` names `claude auth login` and `claude setup-token`
* Remote Control: Fixed a misleading "spawn error: ENOENT" when a session's working folder is missing; the error now names the folder
* \[VSCode] Fixed a window whose sign-in the organization's settings refuse starting a new Claude Code process in the background every minute
* \[VSCode] Fixed a long word in the chat panel's error banner pushing its close button out of view
* \[Cloud sessions] Fixed reading GitHub Actions logs in cloud sessions: `gh run view --log` and `gh api` log requests now get the log in most environments, not an unreachable redirect
* \[Remote Control] Fixed side-by-side checkouts of one repository looking identical in the environment menu's Remote Control rows; each now shows its own folder name
* \[Claude Tag] Fixed keyboard focus and screen reader announcements in Claude Tag admin setup; pressing Escape in the connect form no longer also closes the Add dialog

**2.1.317**

November 3, 2026

**Added**

* Added a warning to `/schedule` when a new cloud scheduled task gets connectors you did not ask for, with how to remove them
* Added a check that asks before a web or shell tool call sends your account email address to the network
* Added `onFailure: "block"` for Agent SDK hook callbacks, so a callback that fails blocks the action instead of letting it run
* Added a notice in Claude Desktop's Code tab when your organization's remote managed settings haven't loaded for the session, and another once they do
* Added a notice when auto mode's check has no answer for a subagent's tool call, which used to leave nothing in the main view
* Added `anthropic.plan`, `anthropic.seat_type`, `anthropic.provider` and `anthropic.custom_base_url` to OTel metrics, events and spans
* Added a cost report to the Claude apps gateway admin API, `GET /v1/organizations/analytics/cost`, for reading past spend over a date range in total, per developer, per day or per IdP group
* Added a daily record of each developer's IdP groups on Claude apps gateways with `admin:` set, kept for `admin.identity_retention_days`, which the cost report groups by
* Added `CLAUDE_CODE_DISABLE_NESTED_SESSION_ID`: set it to `1` on a self-hosted runner to have `claude -p` run inside a session use that session's ID and transcript, as in earlier versions
* \[Cloud sessions] Added a link card to cloud sessions, so you can open or decline a link an MCP server asks you to visit instead of the request going unseen

**Changed**

* Changed SendMessage so a message to a running background agent arrives earlier: its running command moves to the background, without being stopped
* Changed subagents and teammates on a different model from the main conversation to use that model's saved effort level or its default, instead of the session's effort level
* Changed exit to skip the "Background work is running" prompt for plugin monitors
* Changed the built-in `plugin-authoring` skill to offer once, after a mod you built works, to help share the mod
* Removed the Read tool's "file unchanged since your last Read" stub: reading an unchanged file again returns its content
* \[Cloud sessions] Changed the organization environment dialog in admin settings to the personal dialogs' short layout: each section opens from a row, and unsaved input asks before closing
* \[Claude Tag] Changed newly pasted artifact links in Slack to show a simpler card with an Open button that opens the artifact in Claude, instead of Slack's side panel

**8 improvements**

* Improved the error shown on Microsoft Foundry when Azure credentials can't be loaded: it now says to check or refresh them, and reports as `cloud_credential_error`
* Improved `/design-sync` to say up front when your design system has moved to Claude, and stop before building instead of failing at upload
* Improved the startup error when a required Claude apps gateway can't be reached: it points to the network instead of a sign-in, and says when the gateway's TLS certificate can't be verified
* Improved the "Resume this session with" hint shown at exit to repeat the flags you launched with (for example `--chrome --debug`) ahead of `--resume`
* Improved how self-hosted runners recover from server errors: after a 5xx other than 501 or 529, a runner's next poll now opens a new connection instead of reusing the one that failed
* Improved how self-hosted runner sessions recover from server errors: after a 5xx other than 501 or 529, a session now opens new connections instead of reusing the one that failed
* Improved how self-hosted runner sessions recover when connections stop answering: after a heartbeat gets no answer, a session now opens new connections instead of trying each idle one in turn
* Remote Control: Improved fork names when the app doesn't set one: a long name keeps its "(fork)" ending, and in sessions started with `claude remote-control` a fork of "Name (fork)" is "Name (fork 2)"

**62 bug fixes**

* Fixed project and local MCP servers disconnecting after the first turn in some Claude desktop sessions
* Fixed auto mode failing every turn when an LLM gateway set as the base URL answers 403 or 422 to its server-side safety check (a 403 with an apiKeyHelper is unchanged)
* Fixed `claude auth status` exiting before a slow token refresh was saved, which could sign you out on the next run
* Fixed a project's `effortLevel` setting being ignored by sessions that an app starts ahead of time and then opens in the project, such as new sessions in the desktop app's Code tab
* Fixed `claude --from-pr` reporting "No conversations found" in projects with many sessions when the linked session was older than the first page
* Fixed the second of two simultaneous permission prompts showing no file path or command on claude.ai and the mobile apps
* Fixed Remote Control and SDK hosts offering "don't ask again" on a mod's tool calls
* Fixed session titles being lost in cloud and SDK sessions when a new message or Stop arrived while the title was generating
* Fixed self-paced `/loop` wakeups sometimes not being scheduled when Claude left a field out of its request
* Fixed auto mode in cloud sessions stopping for approval when the Artifact tool uploaded, wrote to a database or saved a file through the outputs folder
* Fixed skills synced from claude.ai being lost or downloaded again every ten minutes when they can't be written to disk
* Fixed `/schedule` leaving a cloud scheduled task's next run time and link out of its results after creating or updating it
* Fixed screen readers speaking a running subagent's elapsed time and token count on every change in screen reader mode
* Fixed a region or network block (HTTP 403) being shown as a sign-in failure; the error now explains the block
* Fixed Claude saying a working claude.ai connector needed authorization or had failed in cloud sessions when a synced plugin included the same server
* Fixed `claude -p` exiting 0 when a full disk or quota lost its transcript or \~/.claude.json writes; it now prints an error and, in text and json output, exits 1. Full NFS exports may be missed
* Fixed edits to settings files made in the first second or so after launch not taking effect until a settings file changed again
* Fixed old transcripts not being cleaned up on machines where some runs skip cleanup, such as runs using `--setting-sources`
* Fixed deleted agent team inboxes being re-created by a teammate's late message
* Fixed a re-created agent teammate being removed from its team by an earlier shutdown approval
* Fixed stored scheduled tasks being impossible to list or delete after scheduled tasks were turned off
* Fixed Claude deleting your most recently updated `/team-onboarding` guide when asked to delete one without naming which
* Fixed Claude saying a `/team-onboarding` guide was deleted when the server refused the delete
* Fixed the Claude apps gateway hiding Amazon Bedrock's "Input is too long." error, which left sessions failing every turn with "upstream rejected the request" instead of compacting
* Fixed self-hosted runner sessions losing recent turns or the whole conversation when restarted while a plan waited for approval
* Fixed "Prompt is too long" after automatic compaction in sessions whose very large CLAUDE.md changed since it was last sent
* Fixed high memory use and slow startup in headless sessions with many plugins that register commands
* Fixed stdio MCP servers receiving an empty `AWS_BEARER_TOKEN_BEDROCK` when their env config sets it to empty; the variable is now unset, so the server can use the machine's own AWS credentials
* Fixed API requests failing with "unable to get local issuer certificate" behind some TLS-inspecting proxies after a root certificate renewal
* Fixed very long conversations losing their earlier summary when compaction had to shorten its own request
* Fixed a PDF's own metadata being able to make Read and @-mentions under-count its pages
* Fixed `DISABLE_PROMPT_CACHING_OPUS` and `DISABLE_PROMPT_CACHING_SONNET` having no effect on `[1m]`, other-region and undated spellings of the default model
* Fixed `/artifacts` and the Artifact tool's shared list showing no shared artifacts when you have 200 or more of your own
* Fixed Claude treating partial Grep and Glob results as complete when a search hit its time limit
* Fixed OpenTelemetry exports to an `https://` endpoint through a proxy never being sent when they started while another export was still in progress
* Fixed a flood of connection attempts to a proxy that blocks (HTTP 403) OpenTelemetry exports to an `http://` endpoint
* Fixed OpenTelemetry exports hanging indefinitely behind a proxy that never answers; they now time out after 10 seconds, or `OTEL_EXPORTER_OTLP_TIMEOUT` up to 30 seconds
* Fixed resumed sessions telling Claude again about a file change it already knew about
* Fixed Claude sometimes not using a built-in tool in a resumed session after an earlier call failed because the tool was switched off
* Fixed `/remote-control` answering "Unknown command" instead of saying that Remote Control is turned off by the `disableRemoteControl` setting
* Fixed agent team teammates in tmux or iTerm2 panes starting in auto mode when the lead session was in manual mode
* Fixed a background session sometimes losing a just-made change of permission mode when it was upgraded or retired
* Fixed Ctrl+C stopping all running background agents when pressed to clear typed text at the prompt
* Fixed /feedback showing "Enter to confirm" while a report is being sent
* Fixed child processes of a stopped shell command sometimes being sent SIGTERM twice, which could make some programs skip their cleanup
* Fixed `claude -p` run inside a cloud or self-hosted runner session sharing that session's ID: it wrote into the session's transcript, and a restart could resume the wrong conversation
* Fixed `claude -p` run inside a cloud or self-hosted runner session generating a title of its own and sending it to that session
* Windows: Fixed every tool call being refused on some volumes where the native path lookup fails; the working-directory check now compares the folder's identity instead
* Windows: Fixed the session scratchpad and other temporary paths growing with your project's path length in sessions not started by Claude Desktop, which made repositories cloned into them hit the 260-character path limit
* Gateway: Fixed the status line and `/usage` showing a developer's own spend limit as 100% used after their group's pooled budget ran out
* Self-hosted runner: Fixed Claude not seeing the interrupted tool call when a session moves to a new runner and the turn is older than `CLAUDE_CODE_RESUME_INTERRUPTED_TURN_MAX_AGE_MS`
* Self-hosted runner: Fixed an MCP server that was switched off coming back on after the session moved to a new machine, when the session service had refused to save the switch
* \[VSCode] Fixed forked conversations dropping messages: only one of the tool calls Claude ran in parallel was kept, and the last messages a compaction kept were lost, which could leave Claude's answer without the question it answered
* \[VSCode] Fixed a message being lost when Claude did not finish starting in time: the extension now starts Claude once more before showing the error
* \[VSCode] Fixed the sign-in screen opening when a request is blocked for its region or network
* \[VSCode] Fixed the Account panel showing the plan name with a lower-cased second word
* \[VSCode] Fixed file links in a Claude tab opening on top of the chat instead of in another editor group
* \[VSCode] Fixed attachment chips, menus, banners and dialogs in the Claude panel staying small when `chat.fontSize` is raised
* \[VSCode] Fixed `ultrathink` not raising effort for its turn or showing its rainbow when telemetry is off
* \[Cloud sessions] Fixed adding a network secret for a host that already has one silently replacing it; the Add secret form now refuses and points you to the existing secret
* \[Cloud sessions] Fixed new scheduled tasks ignoring your organization's default environment: the form now starts on the one an admin chose instead of the Anthropic-hosted default
* \[Remote Control] Fixed the next message to an idle session going unanswered after you restart `claude remote-control`, when you sent it within a minute of your previous message

**2.1.316**

October 31, 2026

**Added**

* Added `CLAUDE_CODE_DISABLE_ULTRATHINK`, which turns the `ultrathink` keyword off
* Added pooled group budgets to the Claude apps gateway: one monthly budget that a group's members share, on top of each member's own limit, set with `pooled_budget` on the spend limits admin API
* Added `CLAUDE_CODE_DISABLE_LOOPED_CROSS_CERT_DROP` to keep system cross-certificates that certify each other in a loop, for servers whose private CA needs one
* Added `CLAUDE_CODE_SUBAGENT_EFFORT` to set the effort level subagents run at when nothing else names one, instead of inheriting the session's
* Added `managed.policy_mode: layered` to the Claude apps gateway: every policy that matches a developer applies, each merged over the ones listed below it, not only the first
* Added `guardrail.input_tagging` on Claude apps gateway Bedrock upstreams, which wraps prompts in the input tags that an Amazon Bedrock guardrail's prompt attacks filter needs; `all_messages_and_system` also tags the system prompt
* \[VSCode] Added sign-in to a Claude apps gateway from the chat panel, with no terminal needed
* \[Cloud sessions] Added a form card to cloud sessions, so you can fill in or decline a form an MCP server asks for instead of the request being canceled without you seeing it
* \[Cloud sessions] Added a "Catching up…" line that shows while a cloud or Remote Control session you switch back to is still bringing its messages up to date
* \[Code Review] Added a findings-by-severity card to the Code Review analytics page, showing the period's total findings, a daily chart stacked by severity, and each severity's count

**Changed**

* Deprecated fast mode for Opus 4.8 as of October 30, 2026; it will be removed on November 30, 2026. After removal, fast mode requests on Opus 4.8 return an error and do not fall back to standard Opus 4.8. Migrate to Opus 5.5 to keep the speedup
* Changed auto mode so that an `autoMode.allow` list without `"$defaults"` no longer removes the built-in rule on scheduled-task prompts
* Changed server-managed settings for Team and Enterprise logins: settings fetched from Anthropic's API now apply without an approval prompt, and a stored copy that doesn't verify is refused
* \[VSCode] Changed `ultrathink` to run its turn at `xhigh` effort and show in a rainbow in the chat box, as in the terminal
* \[Cloud sessions] Changed network secrets so Enterprise members can add and delete them on their own cloud environments, instead of only viewing them
* \[Claude Tag] Changed a Slack channel's Respond automatically switch to a "How Claude participates" choice on the channel's Configure page and in Claude Tag admin settings

**5 improvements**

* Improved `/code-review` started from the Code tab in Claude Desktop or on the web: cloud and `claude remote-control` sessions now show the findings card, not a plain-text list
* Improved `/diff` on large repositories: each refresh usually runs one fewer full-repository git command, and refreshes are spaced out when git is slow
* Improved the messages shown when `/ultrareview`, a cloud session or a cloud agent finds no GitHub remote: they now say to create a repository at [https://github.com/new](https://github.com/new), and `/ultrareview` no longer suggests a `gh` command that `gh` rejects
* Improved SSL certificate errors to name the likely causes, among them a server that leaves out an intermediate certificate, and the fix for each
* \[Cloud sessions] Improved the Changes pane for cloud sessions: the note about what the list leaves out is now a badge beside the branch name, not a row above the diff

**34 bug fixes**

* Fixed shell commands being left running on macOS and Linux when Claude Code exits by itself, for example when credentials are refused or a cloud session is archived
* Fixed bash aliases with line breaks in their value (except in Git Bash), and functions whose names start with a dash, being garbled or lost in the Bash tool's shell
* Fixed bash scripts started from the Bash tool stopping after their first command when `SHELLOPTS` is exported
* Fixed PowerShell hooks not blocking on exit code 2 when the command begins with a type cast, `param`, `using` or an attribute
* Fixed some network requests hanging when a compressed response was cut off or corrupted
* Fixed `sonnet`, `opus` and `haiku` on Vertex AI and Amazon Bedrock showing an error mid-session instead of switching to an older model when the newest is not yet available to the account or region
* Fixed the Claude apps gateway not checking every model a request names against `availableModels`, `deniedModels` and `models`; a request that names a blocked model now gets a 400 naming the field
* Fixed `claude auth login` refusing to run where managed settings require a Claude apps gateway; in a terminal it now shows the gateway sign-in
* Fixed `--restricted` sessions uploading files from outside the working directories when a Read allow rule covered them
* Fixed prompts containing invisible characters needing a second Enter to send; plain prompts now send cleaned on the first Enter, and commands still wait for review
* Fixed sub-agents that inherited a parent sub-agent's model moving to the main model when a background job or message woke them
* Fixed a managed `autoMode.allow` list without `"$defaults"` getting the built-in exceptions back from a host app's `--settings`, a first rule added in `/permissions`, or `/auto-mode-setup`
* Fixed cloud sessions and cloud scheduled tasks not being marked as failed when auto mode stopped a turn because the server returned no safety verdict
* Fixed `claude -p` text output sometimes not saying why auto mode stopped a turn when a background agent was still running
* Fixed `CLAUDE_CODE_AUTO_MODE_SERVER=1` being ignored in sessions started by a host application (such as Claude Desktop) behind a proxy or LLM gateway with experimental betas turned off
* Fixed plugin MCP `headersHelper` scripts receiving a corrupted `CLAUDE_PLUGIN_ROOT` and server URL when a credential-named environment variable was set to a switch value such as `1`
* Fixed the SDK `register_repo_root` control request not loading the CLAUDE.md of a directory outside the working directory (with `CLAUDE_CODE_ADDITIONAL_DIRECTORIES_CLAUDE_MD=1`)
* Fixed the Artifact tool showing `?` for artifact database access rules at the `self` level, and not quoting those rules back when it refuses a republish that would drop them
* Fixed `/model <id>` not warning when the model isn't recognized by this version and auto-compact will assume a 200K context window
* Fixed the "hold space to speak" hint using up its three showings in one session, and showing an empty key when push-to-talk is unbound
* Fixed Grep and Glob never returning when the search process is killed at the timeout but does not exit, seen on Windows
* Fixed a rare case where resuming a conversation did not restore its plan, when `/clear` or `/resume` had been run while part of that conversation was still being saved
* Fixed first-run setup dropping words from the security notes and the terminal-setup explanation in narrow terminals
* Fixed the Enterprise survey card taking a typed 1 or 0 after a short pause; a typed answer now needs Enter
* Self-hosted runner: Fixed a message sent while Claude was working being answered after a Stop, once the session's process had been replaced
* Self-hosted runner: Fixed an MCP server's on/off switch sometimes being lost when a session moved to a new machine
* Windows: Fixed the Bash tool losing your aliases and functions in Git Bash when the rc file sets errexit and pipefail and only winpty aliases, or none, are defined
* \[VSCode] Fixed the missing Effort slider, Ultracode switch and model name when the model setting has the `[1m]` tag, such as `opus[1m]`
* \[VSCode] Fixed saved `/btw` side-question history being deleted too early while a settings file has errors
* \[VSCode] Fixed a conversation coming back in Auto mode after a reload or restart when its plan was approved with "Yes, and manually approve edits"
* \[Cloud sessions] Fixed file search in a cloud session's Files pane showing folders as ../.. paths after Claude changed directory; results now show their path from the project's root
* \[Claude Tag] Fixed Claude refusing to edit or append to a canvas it made in a Slack channel, from that channel, once the canvas was also shared to another channel or a DM
* \[Claude Tag] Fixed untagged replies going unanswered in a Slack Connect thread when both organizations have installed Claude and Slack delivered the reply to the other organization's app
* \[Claude Tag] Fixed a cloud scheduled task's live status checklist in Slack staying half-done; a run can now edit the top-level messages it posted during that run

**2.1.314**

October 30, 2026

**Added**

* Added `permissions.blockWritesOutsideWorkingDirectories`: Write, Edit and NotebookEdit refuse paths outside the working directories in every permission mode
* Added an optional `groups` list to Claude apps gateway upstreams: only developers in the listed IdP groups are sent to that upstream, on failover too
* Added `guardrail_trace` to Claude apps gateway Bedrock upstreams, to log which Amazon Bedrock guardrail filter fired on a request, without the matched text
* Added idle compaction to VS Code and Claude Desktop's Code tab: a 200K+ token conversation left idle is summarized, and the summary is used on your next message if the prompt cache has expired
* \[Cloud sessions] Added an Include completed button to the Scheduled tasks page when finished one-off tasks are the only ones hidden, so you can show them without opening the Sort menu
* \[Claude Tag] Added a dismissible link to the Claude Tag API docs on the Bundles and Channels tabs in admin settings, for Enterprise organizations with Slack connected

**Changed**

* Updated the `/claude-api` skill: its Datadog setup for API tracing now sends the `dd-llmobs-enabled: true` header, as the Console does, and its `ant` install instructions drop the outdated macOS `xattr` step
* Updated the bundled dataviz skill to advise printing y-axis tick labels in full under 10,000, and horizontal ones in full under a million where they fit
* Updated the bundled dataviz skill to answer donut and pie chart requests with ranked bars or a segmented bar that prints its values
* Changed Claude's file tools to ask before editing the local copy of your organization's server-managed settings, as they do for your settings files
* Changed `/ultrareview` to check workspace trust before it runs git, as `claude ultrareview` does
* Changed the Bash tool's shell to clear any inherited `which` alias or function and to stop passing exported `which`/`unsetenv` functions to commands, so `which` is the system command or zsh builtin
* Changed `/permissions` Recently blocked to refuse approving a call you can't read in full, including one the terminal is too short to show
* Changed auto mode in Cowork cloud sessions: a hook's allow of an MCP tool call now counts as no answer, so the classifier or a permission prompt decides
* Changed hook `if` conditions such as `Monitor(tail *)` to match the Monitor tool's shell commands as `Bash(tail *)` matches Bash's
* Changed the `claude-api` skill to ask to read a Managed Agents workflow run's workflow before changing the agent to improve that run
* Changed flagged requests to retry on another model, not end in a refusal, when `ANTHROPIC_DEFAULT_OPUS_MODEL`, `availableModels` or `deniedModels` leaves only an older Opus model, or none
* Changed idle compaction to also run for subscribers with telemetry turned off, and on Bedrock, Vertex, Foundry and LLM gateways once the one-hour prompt cache is on
* Changed `FORCE_HYPERLINK=false` (also `no` and `off`) to turn hyperlinks off instead of on
* macOS: Changed `git grep` in most commands that Claude runs to use the C locale, to avoid a reported memory leak in macOS's regex library on files that aren't valid UTF-8
* \[VSCode] Changed `CLAUDE_CODE_DISABLE_CFC_PROMPT` to also stop the extension adding the Claude in Chrome instructions to a session's messages; the browser tools stay available
* \[Cloud sessions] Changed cloud sessions from the web, desktop and mobile apps to start even when a setup script exits with an error, instead of failing to start

**16 improvements**

* Improved memory use in long headless and SDK turns that run many subagents: the parent session no longer keeps each subagent's tool results until the turn ends
* Improved prompt history: Ctrl+R now matches text inside collapsed `[Pasted text]` pills
* Improved the `/design-sync` upload prompt to show the folder, the project and the files it will upload or delete
* Improved `/permissions` review tab, now called Recently blocked: the footer says what Esc will do with marked rows
* Improved auto mode's blocked calls: messages name the command, say Claude may retry and auto mode checks again, and point to `/permissions` to review
* Improved permission prompts: a long reason takes fewer rows, so it pushes the command being approved off the screen on fewer terminals
* Improved the cloud session error shown while a request refused for your claude.ai login is still being retried: it now also suggests `claude auth login`
* Improved the behavior of stored claude.ai, Team, and Enterprise logins when MDM and remote settings differ on base URL or `apiKeyHelper`
* Improved `/config` in agent view to say how to stop agent view opening by default
* Improved session auto-titles: a session that starts with a skill or a prompt-based command such as `/security-review` now gets a title from it instead of staying untitled
* Improved `--resume` speed and memory use on damaged transcripts
* Improved `/context` speed in sessions with ten thousand or more MCP tools
* Self-hosted runner: Improved the error shown when a session's branch isn't on the git remote: it now covers a never-pushed branch, says how to fix each case, and no longer suggests retrying
* \[Cloud sessions] Improved scheduled tasks: runs in Anthropic's cloud now load the plugins enabled on your claude.ai account
* \[Cloud sessions] Improved Test connection for GitHub Enterprise in admin settings to also connect the way cloud sessions do, and to warn you when that second test fails
* \[Cloud sessions] Improved cloud session transcripts: a rename row now names the new title, and repository and environment lists show as a table instead of one line of JSON

**81 bug fixes**

* Fixed sessions failing turn after turn with "Invalid effort level" when an organization's admin caps a model's effort: Claude Code now lowers the effort, retries, and says which level it uses
* Fixed `claude -p` exiting with code 0 and no output when startup failed; it now prints the error and exits 1
* Fixed Bedrock sessions with many images failing every turn and `/compact` with "400 Input is too long." instead of removing older images and compacting
* Fixed Microsoft Foundry sessions failing when the resource has no deployment for the default Sonnet, Opus or Haiku model: Claude Code now falls back to an older model of that family
* Fixed repeated refused requests behind a gateway that doesn't accept tool search's `tool_reference` blocks: the request is sent again once without tool search, and the session remembers
* Fixed TLS connections failing with `UNABLE_TO_GET_ISSUER_CERT` when the system certificate store holds a renewed root certificate that is cross-signed with its predecessor
* Fixed MCP servers that also work without sign-in showing "needs authentication" after their stored sign-in stopped working; they are now used signed out
* Fixed `claude mcp logout` reporting success when the MCP sign-in was not removed, for example while the macOS keychain is locked over SSH
* Fixed extra sign-in renewals when several sessions share an Anthropic profile login and the credentials lock is busy
* Fixed `claude ultrareview` and `claude remote-control` asking the workspace trust question in a CI job that has a terminal; with `CI` set they now refuse an untrusted folder at once
* Fixed an administrator's TLS trust settings in managed settings not being applied in Claude Desktop sessions
* Fixed model switching being refused on machines with managed plugin settings when one of your own `--plugin-dir` or `--plugin-url` plugins had a broken manifest or failed to download
* Fixed the Bedrock and Vertex model upgrade offer coming back at every start when managed settings pin the model
* Fixed `forceRemoteSettingsRefresh` set only in remote managed settings no longer applying once the stored copy had expired, which let sessions start without policy when the server could not be reached
* Fixed "Continue automatically at usage limit" continuing more than three times without a prompt from you when a task restarted itself between waits (a /goal check-in, a background or scheduled task)
* Fixed background and cloud sessions started with Ultracode turning it back on at their next start after it had been switched off
* Fixed the last broken reply and its retry prompts staying in the conversation after Claude gave up on a tool call that could not be parsed
* Fixed a PreCompact hook with very large output making compaction fail or repeat; each hook's output is now cut at 10,000 characters
* Fixed background diff refreshes briefly taking the repository's index lock, which could make a git command run at the same moment fail with "Unable to create '.git/index.lock': File exists"
* Fixed markdown tables jumping between grid and stacked layouts on half-typed rows while streaming, and long tables falling back to raw pipes
* Fixed the /resume picker showing the text of CLAUDE.md or CLAUDE.local.md as a session's title when the session only ran slash commands
* Fixed `/btw` answering from the main conversation when asked from a subagent's open transcript
* Fixed pasting an image over SSH to a Linux machine doing nothing silently; the prompt now says to copy the file over and paste its path
* Fixed `claude remote-control` sessions that failed to start when the session service was slow for a moment: the worker's registration is now retried with growing waits
* Fixed model switches over Remote Control that take over 8 seconds getting a "still pending" error instead of the final result
* Fixed the `sandbox.excludedCommands` setting description saying listed commands always run outside the sandbox; it now says every command in a call must match an entry
* Fixed shell and MCP calls that auto mode, a deny rule or a PreToolUse hook blocked, or that otherwise did not run, reading as if they ran in a collapsed tool group
* Fixed sandbox protections not applying to a worktree entered by `claude -p --resume` or `--continue`
* Fixed hooks matching Bash not running on shell commands started by the Monitor tool; such hooks can block or ask, but not approve or rewrite those commands
* Fixed a settings file excluded with `--setting-sources` still supplying some settings, such as auto mode rules and saved permission consents
* Fixed auto mode reporting a call as blocked, and listing it in `/permissions`, when its safety check gave no verdict
* Fixed a Claude apps gateway Vertex upstream hanging for minutes when a Google token endpoint accepts the connection and never answers
* Fixed the Claude apps gateway's start-up warning for a deprecated Claude Desktop key that it still serves as written saying "stops being accepted" after the key's end date
* Fixed `/upgrade` opening the browser and starting a new login for plans billed through the App Store or Google Play; it now says where to change the plan
* Fixed `--resume`, and rewinding past a switch to another model after a refusal, moving a session on a model name Claude Code doesn't recognize to a different model
* Fixed requests failing when a gateway or cloud provider refuses one of Claude Code's beta headers by name: the request is sent again without it
* Fixed model IDs spelled with a dot behind an LLM gateway, such as `claude-opus-4.8`, being treated as an older model with the wrong context window, output limit, effort, thinking mode and cost
* Fixed Remote Control clients showing a stray "Compacted (ctrl+o to see full summary)" row after /compact
* Fixed the cloud sessions tip and the Remote Control idle notice showing when an organization's policy turns those features off
* Fixed a resumed claude.ai cloud session making a model call nobody asked for when the previous worker stopped just after receiving a new chat's files
* Fixed WebFetch in Cowork cloud sessions silently dropping a PDF's text past 100,000 characters; it now says how much was unread and where to read on
* Fixed Claude being told only that a command was declined after you stopped it with Esc or Stop in a cloud session or the IDE; it now also hears that the command may have run
* Fixed blank lines at the top of a code block disappearing when the code block opens a quote
* Fixed a blank line appearing above some `⎿` rows in the transcript view (Ctrl+O)
* Fixed vim mode `dw`, `dW`, `yw` and `yW` carrying on past the end of the line, and made `w` and `W` stop on empty lines
* Fixed x and Enter in the agent panel sometimes acting on the wrong agent when another agent started or finished
* Fixed pasted text and dragged-in files being lost in Claude's question dialog unless the "Other" row had focus
* Fixed pasted text being lost when a row in the prompt footer was selected
* Fixed vim mode `p` over a character selection ignoring whether the yanked text was whole lines
* Fixed vim mode `aw` and `iw` taking the line break at the end of a line
* Fixed ↓ selecting footer items hidden by the ? help menu, the command list or a paste hint
* Fixed Esc on a command's panel, such as `/btw`, also interrupting the subagent whose transcript is open
* Fixed the welcome header in fullscreen mode showing the session's model while viewing a subagent or teammate that runs on a different model
* Fixed the fullscreen transcript being left mid-conversation after "Restore conversation" in the rewind menu while scrolled up
* Fixed a rare case where a deleted session could reappear in the resume list as an almost empty entry
* Fixed prompts containing tags such as `<bash-stdout>` or `<local-command-stdout>` not being acknowledged to a local stream-json host
* Fixed sessions staying untitled when the first prompt failed (for example on a usage limit) and the conversation continued afterward
* Fixed the skill file watcher checking every removed skill kept in `~/.claude/skills/.trash`, which added file system load that grew with each removal
* Fixed the session name from /rename disappearing while Claude asks for permission or a plan decision, so side-by-side sessions stay identifiable
* Fixed background sessions that fail to start being reported as a deleted daemon binary when the binary is still on disk
* Fixed the tip and idle reminder about push notifications appearing when the push settings in `/config` are hidden or your organization has turned off Remote Control
* Fixed `~/.claude/skills/.trash` and `~/.claude/plugins/.trash` growing without limit: each now holds about 1024 entries, whatever `cleanupPeriodDays` says
* Fixed the Bash edit diff listing a whole file as changed when a CRLF file under git's line-ending conversion was re-saved unchanged or had one line edited
* Self-hosted runner: Fixed an idle session moving to another runner instead of pausing when the runner's request to pause it lost its connection before Anthropic answered
* \[VSCode] Fixed "Clear authentication" for MCP servers reporting success when the saved sign-in could not be removed
* \[VSCode] Fixed missing spinner and Stop button while a queued message's hooks run
* \[VSCode] Fixed session group changes that cannot be saved, such as a delete, failing silently; an error notification now appears
* \[VSCode] Fixed Cmd+F / Ctrl+F not opening the find widget in the plan preview tab
* \[VSCode] Fixed the voice dictation shortcut (Ctrl+D) doing nothing under non-Latin keyboard layouts such as Russian, Greek or Hebrew
* \[VSCode] Fixed missed one-time saved scheduled tasks being deleted without asking when the extension opened without a chat
* \[Cloud sessions] Fixed recently used self-hosted environments never appearing among the recent environments on the new session card
* \[Cloud sessions] Fixed cloud sessions reporting uncommitted changes every turn after Claude moved a branch to a commit it had pushed from another worktree
* \[Cloud sessions] Fixed the self-hosted environment details dialog in admin settings squeezing its content out of view in very short windows or at high zoom; the dialog now scrolls
* \[Cloud sessions] Fixed the permission mode picker staying on Auto after a running cloud or Remote Control session refused the switch; it now shows the mode in use and tells you
* \[Remote Control] Fixed the permission mode button in Remote Control sessions showing the wrong mode until you typed; while your computer is online it now shows the real mode on open
* \[Claude Tag] Fixed `@Claude !restart` giving up after one failed workspace check in channels shared across Enterprise Grid workspaces; it now retries, then asks you to run it again
* \[Claude Tag] Fixed a second confirmation DM and channel note when you connect your Claude account from Slack twice from the same link within a few minutes
* \[Claude Tag] Fixed follow-up messages in Slack showing no sign of progress while Claude's session waits for a self-hosted runner; Claude now posts a wait notice in the thread
* \[Claude Tag] Fixed Claude sometimes not answering a tag in its own thread in Slack Connect channels where both organizations have installed Claude
* \[Claude Tag] Fixed Retry on plugin and skill pages in Claude Tag admin settings discarding unsaved access changes after a failed load; your edits now stay in place
* \[Claude Tag] Fixed the repositories control in Claude Tag admin settings showing the same action twice; its menu now lists only what the button doesn't already do

**2.1.312**

October 27, 2026

**Added**

* Added `oidc.user_id_claim` to the Claude apps gateway, to identify people by an id_token claim other than `sub`, such as Microsoft Entra ID's `oid`
* Added click to send: in fullscreen, clicking the "to send now" hint under a queued message sends it right away, as its key does
* \[Cloud sessions] Added an effort level to the model picker when you create or edit a routine that runs in the cloud
* \[Cloud sessions] Added a Bash editor with colors, line numbers and a Copy button to the setup script box in cloud environment settings

**Changed**

* Changed Bedrock, Vertex, Foundry and Mantle to use the shorter system prompt for model names Claude Code doesn't recognize, such as custom deployment names and inference profile ARNs, even when they front Sonnet or Haiku; set `CLAUDE_CODE_SIMPLE_SYSTEM_PROMPT=0` to keep the full prompt
* Changed automatic model switches after a flagged message to also cover model names Claude Code doesn't recognize, such as custom deployment names; set `CLAUDE_CODE_DISABLE_REFUSAL_FALLBACK=1` to turn them off
* Changed usage limit messages to call the 5-hour window the "5-hour limit" instead of the "session limit"
* Changed cloud sessions started from the CLI to get their names and branch names from the server
* Changed prompt and agent hooks to run at most 24 at a time per session, sub-agents included, plus at most 12 that have waited longer than their event's timeout; a `timeout` under 1 second now counts as 1 second
* Changed a subagent's `autoCompactWindow` to lower the window set by `CLAUDE_CODE_AUTO_COMPACT_WINDOW`, where it had no effect before; it still never raises that window
* Changed OpenTelemetry `mcp_server.name` to report the real name of fixed-URL remote MCP servers declared by plugins from the official Anthropic marketplace, instead of `custom`
* Changed Claude Code to stop sending the `claude_code.safety_event` OpenTelemetry event
* \[VSCode] Changed usage limit resets to show a clock time ("Resets at 3:10 PM") and to say "5-hour limit"

**Improved**

* Improved the prompt's effort indicator: a change made mid-task now says it may wait for your next message, and the note clears when it no longer applies
* Improved WebFetch errors in cloud sessions: a host that does not resolve is now explained as possibly outside the allowed network domains, so Claude names the host to allow
* \[Cloud sessions] Improved the step shown when Claude adds a repository to a cloud session: opening it now shows a short table of what happened instead of raw JSON
* \[Claude Tag] Improved Claude Tag's retry notice in Slack to name the model in use, or say rate limits were hit, instead of a generic API error

**22 bug fixes**

* Fixed managed settings and organization policy not being fetched for the rest of the session after signing in from the VS Code extension
* Fixed Claude overwriting a very large CLAUDE.md, rules file or @-included file in a subdirectory after seeing only its start; Write now asks Claude to read it all or edit in place
* Fixed per-directory and `paths:` skills not being found after a Bash `cd` deeper into a git repository
* Fixed a rare case where the first reply after resuming a session in the terminal could be missing the next time the session was resumed
* Fixed a command with an invalid name stopping all commands from loading, which could leave `claude -p` with no output
* Fixed the Read tool sometimes failing on PDF pages with "pdftoppm failed: Could not write image" when the clean-up of old session files ran at the same time
* Fixed the spinner, OpenTelemetry `effort` values and transcripts naming a newly picked effort level during a task before the model applied it; they now show the level in force
* Fixed the `/model` and `/effort` cache warning saying the re-read waits for your next message; a change made while Claude is working can trigger it sooner
* Fixed some sessions showing as waiting on you when the last message only mentioned items waiting on you mid-sentence
* Fixed agent view restoring input text on the next launch after it was cleared with Ctrl+C just before exiting
* Fixed agent view reopening in shell mode after exiting with Ctrl+D from an empty `!` input
* Fixed vim mode `d`, `c` and `y` with a `gj` or `gk` count larger than the lines left deleting or copying text; like Vim, they now only move the cursor
* Fixed `/verify` showing a long description meant for Claude in `/help` and the `/` command menu instead of a short one
* \[VSCode] Fixed sessions ending on a bare exit code when your organization's settings couldn't be loaded or were refused at startup; the tab now says why and offers Retry or Sign in again
* \[Cloud sessions] Fixed resending an unchanged message after a failed send in a cloud session sometimes running it twice
* \[Cloud sessions] Fixed a failed cloud environment creation showing its error only as a toast outside the open dialog; it now appears inside the dialog
* \[Cloud sessions] Fixed Edit in a routine's menu on the Routines page going to the routine's page without opening its edit dialog
* \[Remote Control] Fixed an unarchived Remote Control session showing as working until a computer reconnected; it now shows as idle
* \[Claude Tag] Fixed a Claude Tag channel's on/off switch and agent settings falling back to workspace defaults when an older private Slack channel goes public and gets a new ID
* \[Claude Tag] Fixed Claude in Slack not replying in channels whose environment has network access set to None
* \[Claude Tag] Fixed Claude in Slack sometimes posting a file in the wrong thread when it was answering in another thread of the same channel
* \[Code Review] Fixed Code Review reviewing an outdated commit, or none at all, when GitHub delivered a push event late; it now reviews the pull request's current commit

**2.1.311**

October 26, 2026

**Added**

* Added `--hold-idle-file` and `--max-hold-min` to `self-hosted-runner`, to keep an idle session while your host reports processes it left running
* Added a tip for the Explanatory output style, shown when you ask Claude for explanations
* \[VSCode] Added syntax coloring to code blocks in Claude's replies, in light, dark and high contrast dark themes
* \[VSCode] Added a "Running UserPromptSubmit hooks" spinner status and screen reader announcement for slow UserPromptSubmit hooks
* \[Claude Tag] Added a Skills view to Claude Tag analytics showing how often Claude runs each attached skill in Slack channels and which go unused, with Usage links in admin settings

**Changed**

* Changed `ultrathink` in the interactive terminal to run its turn at xhigh effort on Opus 5.5, Sonnet 5.5, Haiku 5.5 and Fable 5.1 through Anthropic's API; typed while Claude is working, it raises the rest of that turn
* Changed the `ultrathink` rainbow to appear only where the keyword can raise effort, and not when the word is quoted or part of a file path
* Changed Ctrl+D in agent view to match the prompt: on an empty input, pressing it twice exits
* Changed `--output-format json` and `stream-json` output to write DEL, C1 control and Unicode format characters inside strings as `\uXXXX` escapes; parsed values are unchanged
* Changed model names and IDs to drop the `[1m]` suffix and its label on models where the suffix has no effect; the suffix is still accepted
* Changed startup warnings about permission rules in settings files to show once per user until the rule changes
* Changed `/code-review` to tell Claude to put the effort level first and use max only when asked
* Changed `DISABLE_COMPACT` in settings files and in a mod's `$.env.set` so they can only turn compaction off, not back on
* Changed Claude Code on Bedrock, Mantle, Vertex, and Foundry to load model settings from a signed file on downloads.claude.ai; set CLAUDE_CODE_MODEL_CATALOG=off to turn this off
* Changed sessions that set `CLAUDE_CODE_SYNC_SKILLS` with feature-flag fetching off to reuse a claude.ai skills list up to 10 minutes old that another session on the machine fetched
* Changed clicks on scrollbar arrows and bars in fullscreen lists to act when the mouse button is released, so moving off the scrollbar before letting go cancels the click
* Changed `claude purge` to say it deletes data only on this computer, not anything stored by Anthropic
* \[VSCode] Changed the extension to start Claude Code sessions with `DISABLE_TELEMETRY` set while VS Code's telemetry setting is off, so they send no usage metrics or error reports and fetch no feature flags
* \[VSCode] Changed the session list side bar to load Web sessions when the Web tab is first opened, not at startup
* \[Claude Tag] Changed Claude Tag admin settings to show a lock instead of # for private Slack channels that your own Slack account can see

**16 improvements**

* Improved startup time for Pro and Max accounts by skipping two network requests on launches within an hour of the last check
* Improved `/teleport` and `claude --teleport` to warn when a compacted cloud session loads from its last compaction, so the messages it summarized aren't in the local copy
* Improved the messages shown when a background session's process exits: they no longer promise a restart that isn't coming, and they say how to resume the session
* Improved artifacts with several views: Claude now routes each view on the link's `#name` and no longer says the address bar stays the same as you switch views
* Improved shell commands that reach their timeout: the result now shows the output so far and says the command is still running in the background
* Improved compaction: when the model's reply has no summary in it, Claude Code now usually asks for the summary once more before it replaces the conversation
* Improved the Artifact tool's choice between a page and a document: explainers and visual or interactive work become artifact pages; documents are for writing people keep editing or pass around
* Improved startup time for launches whose only arguments are options and their values, such as `claude --model opus`
* Improved the "Connection dropped" API error: it now says where to look first (the proxy or gateway in use, else VPN or firewall; Anthropic API only, Bedrock, Vertex and Foundry are unchanged)
* Improved screen reader mode: deleting a rule in /permissions says "Deleted allow rule …" right away
* Improved the message shown when a pasted sign-in code is refused: it now says the code may have expired or been used, and to sign in again
* Improved Slack connector sends: Claude now checks a channel's topic for posting rules before messaging a channel you didn't name
* Improved screen reader mode: Claude's questions are listed as "Questions: Color (answered), Pages", without arrows or symbols
* \[Claude Tag] Improved Claude Tag routines that run in a new session: a run with nothing to report can now end without posting a throwaway message to the channel
* \[Code Review] Improved Code Review's check run to say no further automatic review will start when the model still can't analyze a change on the automatic retry
* \[Code Review] Improved Code Review reliability: a review whose session fails to start because of a transient server fault is now retried once automatically, and its check run says so

**56 bug fixes**

* Fixed long freezes at startup and after reading or editing files when a CLAUDE.md file holds a very long list item
* Fixed interrupting Claude not taking effect until a timeout while an MCP server had not answered a resource read or a skill was still downloading
* Fixed standard-context sessions stopping with "Usage credits required for 1M context" when a request ran over 200K tokens; Claude Code now compacts the conversation and continues
* Fixed Write and Edit stalling for up to 5 seconds after they ran, and reporting 0 lines changed, when changing thousands of lines in a file
* Fixed subagents being unable to use MCP tools from servers that finish connecting after the subagent starts
* Fixed Claude seeing stale MEMORY.md and CLAUDE.md content right after automatic compaction when those files were edited earlier in the session
* Fixed `claude -p` and SDK sessions saving transcript messages out of order or keeping messages that were taken back
* Fixed `SubagentStop` hooks running about twice a minute for each running subagent instead of once when it finishes
* Fixed the @ file picker ignoring `.ignore`/`.rgignore` negation rules that re-include git-ignored files
* Fixed a subagent's isolated worktree being removed while a background subagent it started was still working in it
* Fixed background agents in auto mode that wait on their own shells starting a new main conversation turn on every wake
* Fixed the Bash tool description claiming the working directory always persists between calls
* Fixed the environment block naming a shell commands don't run in, such as fish when the Bash tool uses zsh
* Fixed `claude mcp add`, `claude mcp remove` and `/mcp` naming the current folder instead of the project entry in `~/.claude.json` that holds a local-scope server when run below a repository root
* Fixed `claude mcp list` and `claude mcp get` showing the error code twice on failed-connection lines (for example `ENOENT: ENOENT: …`)
* Fixed Remote Control sessions staying on "Connecting" for about two minutes when a network proxy blocks a startup request
* Fixed messages that Claude sends to a cloud or Remote Control session appearing as your own message in the Claude mobile apps
* Fixed Claude not being told the cause when a file attached to a message sent over Remote Control or to a cloud session could not be saved because the disk was full, or that a message's attachments past the first 20 were left out
* Fixed WebFetch and WebSearch hanging on a stalled response in Cowork cloud sessions; an unfinished request now fails after 300 seconds
* Fixed a background session that crashed between turns not being restarted while it was attached, pinned, or had a scheduled task or wake-up set
* Fixed the "background service did not respond" error suggesting the disabled `claude daemon restart`; it now suggests `claude daemon stop --any` and says it ends background sessions
* Fixed `claude respawn <id>` starting the background service before reporting that no background session matches the id
* Fixed `/effort` not warning about a prompt cache miss in plan mode when the plan model differs from the session model
* Fixed `/ide` saying the VS Code extension was installed before the install finished or when it failed
* Fixed the Write tool's file preview skipping rows and miscounting hidden lines when a line is wider than the terminal
* Fixed ↑ in an agent's chat tab recalling a message that was still waiting to be delivered, so resending it sent a second copy
* Fixed Cowork cloud sessions losing their connectors and most tools after a restart when a plugin or your settings named an `agent`; Cowork cloud sessions now ignore that setting
* Fixed agent teams sessions showing an empty task list when coming back with `--resume`, `--continue`, `/resume` or `--session-id`, including after `/clear` or a crash, and `/branch` writing to the original session's list
* Fixed pasting text that mentions an image file, such as `! open /tmp/shot.png` or `/review look at /tmp/shot.png`, attaching the image and dropping its path from the prompt
* Fixed the feedback draft card showing its 1/2/0 and Esc shortcuts while the prompt has text, when those keys act on the prompt instead of the card
* Fixed a lone backslash in quotes or brackets, like `"\"` or `(\)`, disappearing from Claude's responses
* Fixed agent teammates compacting their history when `DISABLE_COMPACT` is set
* Fixed the rewind menu offering "Summarize from here" and "Summarize up to here" when `DISABLE_COMPACT` is set
* Fixed a finished `/code-review`, or another skill that runs in a sub-agent, running a second time when a cloud or background session restarts
* Fixed long hidden thinking being cut off as idle on Google Vertex AI, Microsoft Foundry and Claude Platform on AWS, where the endpoint sends thinking progress updates
* Fixed `/ide` saying it had installed the JetBrains plugin when nothing was installed
* Fixed Claude Pro and Max subscribers being told to ask their admin when their subscription can't be used; the message now points to billing settings
* Fixed the diff pane opening by itself after an edit in wide fullscreen terminals when it had nothing to show
* Fixed `/mcp` showing a remote server as failed after "Clear authentication" when the server works without sign-in
* Fixed `/mcp` showing "authenticated" for a remote server that Claude Code sends no credentials to
* Fixed a `--plugin-dir` folder of plugins loading as one plugin when an empty `.mcp.json` was at its top
* Fixed `/usage` never showing large prompt-cache misses under "What's contributing to your limits usage?"
* Fixed status line links staying plain text in background sessions after you open them from a terminal that supports links
* Fixed the /rewind confirmation saying the conversation "will be forked" when the later messages are removed from the conversation
* Fixed the /rewind warning that wrongly said manual and Bash edits are never affected by a code restore
* Fixed plan approval in screen reader mode sending feedback you had dismissed with Escape
* Fixed Claude Code retrying requests the API marked not to retry, which could hold a turn for minutes or, in unattended retry mode (`CLAUDE_CODE_RETRY_WATCHDOG`), indefinitely
* Linux: Fixed sandboxed Bash commands failing with `bwrap: Can't create file` when a `--plugin-dir` folder was also an added directory and `permissions.blockReadsOutsideWorkingDirectories` was on
* Self-hosted runner: Fixed a session failing to start when a rate limit (HTTP 429, or a git wrapper that exits 75) blocks an added read-only repository; it now starts without that repository
* \[VSCode] Fixed custom skills and custom slash commands sent from the VS Code or JetBrains panel leaving out the open file or selected lines that ordinary messages include (anthropics/claude-code#102799)
* \[VSCode] Fixed the extension host freezing while the login shell ran its start-up files to read PATH on macOS and Linux
* \[VSCode] Fixed clicking an image in a tool result, or closing its preview, also opening the result's text in an editor tab
* \[VSCode] Fixed voice dictation continuing to record after a message was sent with the Send button; sending now stops dictation first, as pressing Enter already did
* \[Cloud sessions] Fixed routines in Anthropic-hosted environments staying locked after their owner left the organization and rejoined; the owner can now turn them back on
* \[Cloud sessions] Fixed a failed routine API token delete or regenerate showing nothing if the edit dialog had already closed; it now shows an error toast
* \[Cloud sessions] Fixed cloud environment dialogs, including the admin dialog, accepting duplicate names; they now refuse a name another listed environment already has

**2.1.310**

October 23, 2026

**Added**

* Added the Monitor tool and plugin monitors on Bedrock, Vertex, and Foundry, and when telemetry or nonessential traffic is disabled; long foreground sleeps are now blocked there too
* \[Cloud sessions] Added Claude Code cloud sessions and Remote Control permissions to Enterprise custom roles, so Owners can control access to each by role
* \[Cloud sessions] Added a Choose file button to load a cloud environment's setup script from a file

**Changed**

* Changed the error for an MCP tool call that times out in a non-interactive session while the server's elicitation is unanswered: it now tells Claude that no answer came and not to repeat the call
* \[Cloud sessions] Changed turning on Cloud sessions or Remote Control in admin settings to ask for confirmation and list the custom roles that have that permission
* \[Cloud sessions] Changed the cloud environment dialog to open network access, setup script and environment variables from rows instead of listing every editor at once

**6 improvements**

* Improved auto mode's prompt before the first read outside the working directories: it now says when blocking those reads makes shell commands ask for permission
* Improved memory use of non-interactive sessions (`-p`, Agent SDK) during compaction when the transcript file is very large
* Improved a mod's `Image` to draw inside tmux with `allow-passthrough` and `focus-events` on, in kitty, Ghostty, and iTerm2 3.5+ with fullscreen rendering, where it showed only its `alt` text
* Linux: Improved `/sandbox` and the sandbox startup warning to name Ubuntu's AppArmor restriction on user namespaces, and how to lift it, when it keeps bubblewrap from starting the sandbox
* \[Cloud sessions] Improved the session start checklist to show a cloud environment's setup script output in a scrolling box
* \[Code Review] Improved the Code Review admin section to retry the first load and show one Try again banner when it still fails

**14 bug fixes**

* Fixed requests failing behind some gateways and compatible servers that reject the `effort-2025-11-24` beta value or mid-conversation system messages; Claude Code now retries without them
* Fixed background cleanup deleting some recent files, such as pasted images, when `cleanupPeriodDays` is set to a very large value
* Fixed compaction after a "Prompt is too long" error keeping too much of a conversation with dense text, such as base64 or SVG, so the next request could fail again
* Fixed file read permission prompts not showing where a symbolic link leads
* Fixed a question's auto-continue timeout firing the moment the external editor closed after a long edit
* Windows: Fixed PreToolUse and PermissionRequest hooks letting a tool call through when Git Bash is missing and the hook's command is only quoted strings, such as a quoted path
* \[VSCode] Fixed pressing Enter on the plan review card's "Send feedback and keep planning" button approving the plan instead of sending your comments back
* \[VSCode] Fixed the panel showing "Something went wrong" after "Switch branch & continue" on a cloud session opened from Session history's Web tab
* \[Cloud sessions] Fixed failed saves and archives in the cloud environment edit dialog showing no error inside the dialog
* \[Cloud sessions] Fixed failed routine API token actions showing only a toast; the error now appears in the routine edit dialog
* \[Claude Tag] Fixed Claude Tag treating `!` commands such as `!restart` and `!help` as ordinary messages when sent in bold, italic or strikethrough
* \[Claude Tag] Fixed Claude Tag admin channel and workspace pages being replaced by a load error when a background refresh of the bundle list fails
* \[Claude Tag] Fixed Claude Tag's spend limits page in admin settings reporting that no channels match a filter while channel names are still loading
* \[Code Review] Fixed the Code Review admin section hiding its repositories and switches after a failed refresh of the repository list

**2.1.309**

October 22, 2026

**Added**

* \[VSCode] Added a log warning that says what to do when dictation or the extension's own requests fail certificate verification, such as behind a TLS-inspecting proxy

**Changed**

* Updated the bundled dataviz skill to accept APCA as a text-contrast measure (keeping WCAG 2 ratios where AA conformance is required), add an `apca(text, background)` function to its palette validator scripts, and say whether a label inside a colored chart fill should be white or near-black
* Updated the /claude-api skill: service account keys and Workload Identity Federation tokens can now manage OpenTelemetry destinations
* Changed `sed -i` to get the standard Bash prompt and run as written, not a simulated file-edit preview; like other Bash edits, it is no longer restored by `/rewind`
* Changed `claude ultrareview` to require workspace trust: it asks on a terminal, else refuses; scripts pass `--trust-workspace`, which takes no value (put a PR number or base branch before it), or set `CLAUDE_CODE_DISABLE_ULTRAREVIEW_TRUST_CHECK=1`
* Changed the dangerous `rm` and `rmdir` prompt in bypass permissions mode in the Desktop app and VS Code to deny the command at once with a rewrite hint, so unattended sessions keep going
* Changed commands the settings exclude from the sandbox to ask before writing to its write-list paths while the sandbox is enabled but cannot run; the unsandboxed fallback is refused there
* Changed worktree creation and reuse so git no longer fetches objects on demand, in ordinary clones and in partial clones with a Bash sandbox configured; such a partial clone fetches them first
* Changed the `/claude-api` skill to build Managed Agents subagent teams on `multiagent_20261001` with dynamic workflows on by default, instead of `coordinator`

**8 improvements**

* Improved the speed of many git commands Claude Code runs for itself on Windows; on every platform, errors from those commands now show in English even when git is set to another language
* Improved the error when a hooks module is nested too deep to load: it now names the file instead of showing a bare stack-overflow message
* Improved disk-full handling: a Bash command cut off by a full disk now says so and names the folder to free up, and starting on a full temp volume prints a clear message, not a raw ENOSPC error
* Improved the /claude-api skill to offer API tracing alongside SDK tracing when asked to add OpenTelemetry
* Improved the /claude-api skill to check the live docs before saying a feature is unsupported
* Self-hosted runner: Improved sessions that move to a new runner: Claude now sees the tool call that was interrupted, marked as outcome unknown
* \[VSCode] Improved Edit and Write speed in the chat panel: the wait for new problems after each edit is now 0.75 seconds in most cases, down from 1 to 1.5 seconds
* \[Cloud sessions] Improved a cloud session's Changes pane, which now says when it lists only pushed commits or only Claude's edits

**62 bug fixes**

* Fixed sandboxed Bash commands on macOS and Linux running the shell's startup files outside the sandbox before each command
* Fixed macOS sandbox `denyWrite` glob patterns not applying at a path's real location when the pattern's folder is reached through a symlink
* Fixed sandboxed commands and auto-accepted edits being able to modify the MCP config file passed with `--mcp-config`
* Fixed a disabled MCP server being reconnected by a later permission prompt in print and SDK sessions
* Fixed the Bash permission check trusting a variable set by a command whose redirect can fail to open
* Fixed Bash permission checks not prompting for some compound commands that change directory before running git when the `cd` is wrapped or prefixed, as they do for a plain `cd`
* Fixed an `Edit(path)` deny rule not blocking a Bash redirect to that path in some commands that also held a subshell
* Fixed worktree-isolated sessions accepting some locale-prefixed commands the isolation guard should refuse
* Fixed worktree-isolated sessions on zsh accepting some arithmetic commands that the isolation guard should refuse
* Fixed worktrees and branch checkouts that Claude Code creates so they ignore git replace refs, as its other git operations already do
* Fixed profile store write protection not applying when the config directory is reached through a symlink
* Fixed sessions compacting repeatedly after reading files under a very large nested CLAUDE.md; a nested CLAUDE.md over the size limit now loads only its start
* Fixed ctrl+enter (send now) only queuing a message when pressed before the response had started, and restarting a prompt's hooks while leaving the message queued when pressed while those hooks were running
* Fixed key-bound slash commands running in the shell from `!` mode
* Fixed ctrl+o not showing messages from other agents and sessions that are still waiting to be delivered; they now appear in full under the transcript, marked as waiting
* Fixed long tool output previews being cut through an emoji, leaving session transcripts that `jq` could not parse
* Fixed Read reporting "File does not exist" for PDF page ranges in Linux sandboxes that share the parent's `/proc`
* Fixed messages from a Claude Desktop-hosted session sometimes being lost when its connection refreshed
* Fixed features missing from Claude Code sessions in the Claude desktop app when the terminal on the same computer was signed in to a different account or organization
* Fixed the `claude remote-control` status line showing `HEAD` as the branch for a folder that is not in a git repository
* Fixed split-pane agent teammates not inheriting the tool deny and `--tools` rules given on the leader's command line
* Fixed sessions renamed with `/rename` appearing to other sessions under a generated name after a VS Code window reload or a non-interactive `--resume`
* Fixed the `/rewind` list showing "No code changes" for a turn that changed checkpointed files through `/code-review --fix`, a subagent or a shell command
* Fixed `/privacy-settings` showing an out-of-date "Help improve our AI models" value; it now also says when the setting can't be fetched
* Fixed feedback saying "try again later" when your organization does not accept feedback; it now shows the server's reason and where to report a bug
* Fixed oversized /feedback reports failing instead of being resent without the transcript
* Fixed a skill in an `--add-dir` folder being unreachable when another skill already held its name; it is now offered as `<folder>:<name>`
* Fixed `/verify` and `/code-review` not finding a nested package's own skill when its files were changed from the shell
* Fixed the /claude-api skill saying that `ant beta:worker poll --on-work` passes trace context to the command
* Fixed the /claude-api skill's C# tracing setup missing spans from the cloud platform clients
* Fixed the /claude-api skill saying that API spans for requests to Claude Platform on AWS can't join the caller's trace
* Fixed hooks that run in PowerShell not blocking when the hook's program exits with code 2, and on Windows `PreToolUse` and `PermissionRequest` hooks with `"shell": "powershell"` failing open when Git for Windows isn't installed
* Fixed a mod's `turn.step` hook that names a model by alias, such as `haiku`, failing every request with a model error: the alias now resolves to its model
* Fixed plugins and skills synced from claude.ai being removed, sometimes mid-session, after a disk read error
* Fixed artifact publishes and updates being refused for some ordinary pages, such as pages with certain minified scripts or artifacts Claude could not read first
* Fixed Claude asking for permission on each artifact update for the rest of a turn after the conversation was compacted in that turn
* Fixed fine-grained tool streaming staying off on Amazon Bedrock when `ANTHROPIC_BEDROCK_BASE_URL` is set to the default `bedrock-runtime.<region>.amazonaws.com` endpoint
* Fixed the "Waiting for API response" hint flickering behind gateways that send only keepalive pings: routes off Anthropic's backend now wait 45 seconds
* Fixed Claude notifying unrelated GitHub users by writing role names and placeholders as mentions in PRs, issues and comments
* Linux: Fixed sandbox write denies lifting when a background command outlived the session
* Windows: Fixed PowerShell permission checks auto-approving some `Set-Location` or `cd` commands that target the current directory and carry extra arguments; these now prompt for approval
* macOS: Fixed the "Install Command Line Developer Tools" dialog opening each time Claude Code starts on a Mac without Xcode or the Command Line Tools
* Self-hosted runner: Fixed `--startup-timeout-min` stopping a session whose first prompt, such as `/code-review`, was still working in a subagent; a frozen process is still stopped
* \[VSCode] Fixed the Claude panel staying blank after the editor cached an incomplete copy of its files; it now recovers by itself, or says what went wrong and how to fix it
* \[VSCode] Fixed Session history filling up with empty "Untitled" sessions each time you start a new session without sending a message
* \[VSCode] Fixed long slash-command messages such as `/goal` filling the chat panel; they now fold behind Show more like other prompts (anthropics/claude-code#97469)
* \[VSCode] Fixed long messages not folding behind Show more after the chat panel is made narrower
* \[VSCode] Fixed Ctrl+J in the chat input always inserting a newline: it is now left to VS Code and the OS when "ctrl+j" is set to null in the Chat context of \~/.claude/keybindings.json
* \[VSCode] Fixed a mod's "From the … plugin" label above the prompt being drawn over the slash command and @-mention menus (anthropics/claude-code#102981)
* \[VSCode] Fixed an empty list item, paragraph or code block, and list items renumbered from 1, when pasting copied LaTeX math
* \[VSCode] Fixed the feedback error showing only an HTTP status when your organization does not accept feedback
* \[Cloud sessions] Fixed the Add connector list in routine forms saying no connectors were available while they were still loading
* \[Cloud sessions] Fixed the cloud environment editor shuffling environment variables and adding backslashes to values that contain both kinds of quote
* \[Cloud sessions] Fixed the self-hosted environment details dialog in admin settings so its title, tabs and buttons stay in view while only the content scrolls
* \[Cloud sessions] Fixed the "read documentation" tool row in cloud sessions, which showed escaped JSON instead of a readable page
* \[Claude Tag] Fixed Claude in Slack posting a draft you approved for a channel into your DM by mistake; a post with no channel is now refused so it can go to the approved channel
* \[Claude Tag] Fixed Allow and Deny on Claude's approval cards in Slack doing nothing when the session had stopped; your answer now restarts the session
* \[Claude Tag] Fixed Claude ignoring untagged messages in a Slack channel after its workspace moved to a different Claude organization, including unshared channels on Enterprise Grid
* \[Claude Tag] Fixed Claude in a Slack channel posting a threaded reply before reading a newer message someone had just added to that thread
* \[Claude Tag] Fixed the Slack page in Claude Tag admin settings saying no workspaces were connected when the list failed to load; it now shows an error with a Retry button
* \[Code Review] Fixed a finished review showing no check on the pull request when earlier tries to create it failed; a final try now adds a completed check
* \[Code Review] Fixed a push queued behind a running review still starting a review after `@claude review stop`; its check now closes and says why

**2.1.308**

October 22, 2026

* Bug fixes and reliability improvements

**2.1.307**

October 21, 2026

**Added**

* Added `/claude-api api-version` to move Claude API code to API version `2026-10-21`
* Added the `claude_code.safety_event` OpenTelemetry event for each tool call a permission rule, auto mode, a safety check, a hook or the sandbox stopped, prompted or sent back
* \[VSCode] Added a notice on the microphone button when voice dictation stops by itself (15 seconds without recognized speech, or the 2-minute limit), saying why and that the text so far is kept
* \[Code Review] Added `@claude review stop` (also `off` and `pause`) to Code Review, ending an `@claude review always` subscription on a pull request without starting a new review

**Changed**

* Changed the notice Claude gets when the WebSearch budget is used up to also tell it not to query search engines in a browser or through computer use
* Changed the `axScreenReader` setting and `CLAUDE_AX_SCREEN_READER` in a settings `env` block to apply only from user, managed or `--settings` settings (since 2.1.305)
* Self-hosted runner: Changed checkout hooks to be stopped after 30 minutes by default, failing the session's setup; if yours needs longer, raise `--checkout-hook-timeout-min` or set it to `0`
* Self-hosted runner: Changed the certificate file built for Anthropic-managed git to filter its trusted certificates as the CLI does; a `[runner:warn]` line gives the number left out
* \[VSCode] Changed the "still open somewhere else" notice to also cover a Claude process left over from an extension restart, which usually ends on its own within about 10 minutes
* \[VSCode] Changed voice dictation to filter its trusted certificates as the CLI does
* \[VSCode] Changed the extension's own requests to filter their trusted certificates as the CLI does, and to trust the `NODE_EXTRA_CA_CERTS` file named in the environment or in user settings

**6 improvements**

* Improved recovery from unparseable tool calls: Claude Code now retries the call up to twice before ending the turn with an error
* Improved fork subagents launched together: each is now told which launch is its own, so forks are much less likely to try to start each other's work
* Improved browser sign-in: the success page now appears as soon as sign-in completes, without waiting for your account profile to load
* Improved web search errors in cloud and self-hosted runner sessions: a search refused with a 403 that gives a reason now shows that reason instead of a generic "Authentication error"
* Improved the time to the first reply in cloud sessions when one of the desktop app's MCP servers can't connect
* Improved Remote Control connect time for sessions whose transcript contains large pasted images or PDF reads

**26 bug fixes**

* Fixed requests failing with a model-not-found error when `CLAUDE_CODE_DISABLE_1M_CONTEXT` is set and the model is an alias with the `[1m]` suffix, such as `opus[1m]`
* Fixed the `prompt-caching-scope` beta header being sent behind custom `ANTHROPIC_BASE_URL` gateways and on Foundry, where it has no effect
* Fixed MCP servers showing "needs authentication" in `claude -p` on macOS while the login keychain was locked; they now say why, and the next run after an unlock connects without a new sign-in
* Fixed MCP servers being reported as timed out, and staying failed in headless runs, when a macOS or Linux computer went to sleep while they were connecting
* Fixed HTTP MCP tool calls being sent twice when the connection closed mid-call; only read-only or idempotent tools are now retried
* Fixed a turn sometimes starting without an SDK MCP server's latest tools when a background task was running
* Fixed some "Autocompact is thrashing" errors in turns that read many PDF pages, images or other large tool results
* Fixed `/autocompact` in cloud sessions going back to the default window after the session restarted
* Fixed a conversation cleared with `/clear` sometimes coming back when a cloud or self-hosted runner session restarted
* Fixed `CLAUDE_STREAM_FIRST_BYTE_TIMEOUT_MS` being ignored in Claude apps gateway sessions
* Fixed telemetry from Claude Desktop sessions behind a Claude apps gateway being rejected when `OTEL_EXPORTER_OTLP_HEADERS` is set
* Fixed `/permissions` > Recently denied not showing the denied shell command, and auto mode's local classifier ignoring an approval from there when it checks a retried command; approving a row now names the command, not its description
* Fixed `/help` and the `/` command menu showing long model-facing descriptions for bundled skills such as `/claude-api` instead of their short descriptions
* Fixed subagent transcripts recording placeholder token usage and an empty stop reason for streamed responses
* Fixed model switches through the Agent SDK's `setModel()`, and apps built on it, being refused when the API took more than 5 seconds to confirm the model; Claude Code now waits up to 15 seconds
* Fixed a background command stopped through a connected app (such as the desktop app archiving an idle session) being reported to Claude as stopped by the user; the notice now names its output file
* Fixed WebFetch in Cowork cloud sessions reporting a tool error when a site answered with a 4xx status or a robots.txt refusal; it is now a normal result, as in local sessions
* Fixed write tools on a directly configured GitHub MCP server showing a form that closed without creating anything in the desktop app's Code tab
* Fixed Artifact tool reads failing with a connection reset when the server had closed a reused connection
* Self-hosted runner: Fixed sessions with `--use-anthropic-git-proxy` committing a `.claude/settings.local.json` left in the clone by an earlier session
* Self-hosted runner: Fixed archiving or requeueing a session, or stopping the runner, during its checkout hook leaving the hook's processes running and the runner's slot held
* \[VSCode] Fixed a long prompt expanded with Show more covering the whole chat panel: a pinned prompt is now capped at 40% of the panel and scrolls
* \[VSCode] Fixed part of a list item or table cell with LaTeX math pasting as a new list or table in rich text editors
* \[VSCode] Fixed dictation failing behind a TLS-inspecting proxy when `NODE_EXTRA_CA_CERTS` is set only in `~/.claude/settings.json`; it now also follows `CLAUDE_CODE_CERT_STORE`
* \[Cloud sessions] Fixed the repository picker saying "No repositories match" while a search was still running; it now shows "Searching…" until the results arrive
* \[Cloud sessions] Fixed the "Waiting for a runner" status on self-hosted environments being cut off; with on-demand runners it now counts up from your last message and shows failed attempts

**2.1.306**

October 21, 2026

* Fixed `claude -p` inside cloud sessions reporting "Not logged in" when started without the session's environment variables
* Fixed an API error being replaced by "prompt is too long", and an unneeded compaction, in sessions with many MCP tools

**2.1.305**

October 20, 2026

**Added**

* Added `sandbox.allowNestedUserNamespaces` so sandboxed commands on Linux can create user namespaces (Chromium, rootless podman); this lets them get around the sandbox's file protections
* Added `CLAUDE_CODE_RETRY_WATCHDOG_USAGE_LIMIT_RECHECK_MS` so unattended retry mode (`CLAUDE_CODE_RETRY_WATCHDOG`) notices a usage limit that was lifted before its reset
* \[VSCode] Added a "Running start-up hooks" spinner status, with a screen reader announcement, while SessionStart or Setup hooks run
* \[Claude Tag] Added public Slack channels Claude hasn't joined to the Claude Tag admin Add place search, so admins can set one up from there

**Changed**

* Changed `allowedMcpServers` to stop filtering `managed-mcp.json` stdio servers that use `${VAR}` only in `env`: one your allowlist left out now loads on upgrade; use `deniedMcpServers` to keep it off
* Changed plugins that Claude Desktop mounts by path to no longer keep their `allowed-tools` when your organization's managed settings set `allowManagedPermissionRulesOnly`
* Changed the `/artifacts` delete confirmation to take 1 or Enter to keep, 2 to delete, and Esc to cancel; `y` and `n` no longer answer it
* Changed a mod's docked pane to stay within 45% of the terminal's width, including a width kept from a wider terminal
* \[VSCode] Changed the message shown when a session does not start in time and no hook is running: it now leads with the output logs and lists causes instead of pointing to sign-in and network first
* \[Code Review] Changed Code Review re-reviews so they no longer open with LGTM while earlier blocking findings are still open

**6 improvements**

* Improved `/usage`: each warning is now a one-line fix that names its source, and `f` applies the fixes; the same fixes appear in VS Code and `/doctor`
* Improved MCP consent dialogs so an Enter meant for the prompt is less likely to be taken as Accept
* Improved a mod's `Image` to draw its picture in iTerm2 3.5 and later with fullscreen rendering, where it showed only its `alt` text
* Remote Control: Improved the spawn-mode messages: pressing `w` now says the new mode is saved for the folder, and a later `claude remote-control` start that uses the saved mode says where it came from
* \[Cloud sessions] Improved deleting a self-hosted environment so the dialog and error messages say what blocks the delete and what it will affect
* \[Claude Tag] Improved Claude Tag admin pages in large organizations so plugin, skill and bundle edits work while the channel list is still loading

**22 bug fixes**

* Fixed every request failing on Vertex, Bedrock and other providers when the endpoint or a gateway rejects tool search, and behind gateways with ToolSearch disallowed or left out of `--tools` (a 2.1.304 regression): Claude Code now retries without it
* Fixed `/effort` and `/autocompact` settings not applying when the model name differed from a `modelOverrides` value by letter case or a `[1m]` tag
* Fixed new worktrees in a bare repository sometimes starting from local HEAD instead of the default branch, and unchanged subagent worktrees sometimes not being cleaned up
* Fixed Bash commands on a full disk failing with a raw `ENOSPC` file path: the error now says the disk is full and that nothing ran
* Fixed an MCP server passed by a cloud session or by the SDK's `setMcpServers` being replaced later in the session by a same-named server from your own settings
* Fixed Claude naming the wrong model for a subagent's work after the subagent switched to a fallback model
* Fixed cloud sessions and teammates not telling Claude when a compaction had to leave the oldest messages out of its summary to fit
* Fixed more cases of scheduled Cowork cloud sessions waiting five minutes for each subagent whose WebFetch needed a URL approval that nobody was there to give
* Fixed Workflow resume re-running already-completed `pipeline()` and `parallel()` agents instead of serving them from the run's journal
* Fixed Remote Control leaving empty "(session)" entries in `/resume` after switching conversations with `/resume`
* Fixed `/usage` rows being cut off in narrow terminals
* Fixed startup warnings printing as raw text above the logo: they now go to the debug log, and permission rules that restrict nothing show as warning rows under the banner
* Fixed screen reader mode: search boxes now say "Search:" instead of a symbol VoiceOver read as "telephone recorder", and highlighted prompt text, such as Ctrl+R search matches and "ultrathink", no longer has spaces inside words
* Self-hosted runner: Fixed a start script that shares only its stdout with the runner or orchestrator failing with `Resource temporarily unavailable` when `TERM` is set (a 2.1.300 regression)
* Self-hosted runner: Fixed repository access failing since 2.1.296 when a git credential helper or askpass program reads its settings through `GIT_CONFIG`
* Self-hosted runner: Fixed the orchestrator reporting a spawn-runner hook as timed out when a runner it started in the background kept its output open
* \[VSCode] Fixed the spinner cutting off "Compacting..." when your `spinnerVerbs` setting replaces the built-in verbs with short ones
* \[Cloud sessions] Fixed the Cloud environments admin page wrongly refusing to save an existing environment with an "installs packages" error
* \[Claude Tag] Fixed Claude Tag access bundles so a repository that moved to another GitHub account can be added again
* \[Claude Tag] Fixed a routine set up in a Slack DM thread no longer posting after another routine in that thread restarted the conversation; both now keep posting there
* \[Claude Tag] Fixed routines set up in a Slack thread reporting success without posting after the conversation ended; those runs are now skipped and the creator is told
* \[Code Review] Fixed Code Review sometimes not reviewing the newest commit when several pushes landed on a pull request during a review

**2.1.304**

October 19, 2026

**Added**

* Added a transcript line when a plugin that runs first skips one of your mod's hooks, naming the event and the plugin
* Added `decider: "person"` to a mod's `tool.check` answer: only the permission dialog or a host's callback can approve the ask, and it is refused with the mod's reason where nobody can be asked
* Added `e.isReadOnly` to a mod's `tool.check` event, set when the tool call is read-only
* Added `/auto-mode-setup`: a guided setup that reads your project and recent sessions to teach auto mode about your environment, now also available on Bedrock, Vertex, Foundry, Claude apps gateway and telemetry-disabled sessions
* Added `/claude-api managed-agents-secure`, which compares a Managed Agents agent's settings with Anthropic's published security guide, without changing anything
* Added the names of the tools called earlier to the compaction summary in the transcript view (Ctrl+O)
* Added a warning on Pro and Max plans when resuming an inactive conversation would use a noticeable share of your 5-hour usage limit: resume anyway, or start a new conversation and Claude can look up the previous one if you refer to it
* \[VSCode] Added mod drawing in the chat panel for sessions on Amazon Bedrock, Google Vertex AI and Microsoft Foundry, behind an LLM gateway, or with telemetry turned off
* \[Code Review] Added review levels to Code Review: Owners choose Quick, Standard (the default), or Deep for the organization, and can give individual repositories their own level
* \[Code Review] Added an option in Code Review admin settings to review every repository in a GitHub organization, including ones added later, without selecting them one by one

**Changed**

* Changed mods' `settings.read` hooks to receive each settings layer and rewrite the merged settings, so a managed mod can make an organization's setting a ceiling, including the `cleanupPeriodDays` the retention sweep uses
* Changed the `/artifacts` delete confirmation to show numbered choices: 1 or Enter keeps the artifact, 2 deletes it, and y, n and Esc still work
* Changed the question that turns on the mods Claude writes in a session to plain text with no link or session id; it stays up when a new turn starts, and Claude tells you what loaded when you turn them on
* Changed tool search to be on by default behind a custom `ANTHROPIC_BASE_URL`; a 400 or 422 from the gateway is retried without it
* Changed compaction to send Claude the skill list again afterwards; `/reload-skills` now sends only new or changed skills
* Changed skill hooks: the skills of one source (a repo, your own folder, or a plugin) can register at most 1,024 hooks and 16,384 matcher characters per session
* Changed skills under a policy that allows hooks from plugins only: a skill used in the main conversation whose hooks are kept out no longer gets its `allowed-tools`
* Updated the /claude-api skill to use the `ant` CLI on Claude Platform on AWS instead of falling back to the SDK or curl
* Removed the notes from `claude plugin validate` that predicted where a mod's hooks would run
* Removed the "(research preview)" label from the `/fast` dialog title on Opus 5.5
* \[VSCode] Changed background sub-agents to show as one status line under their Agent card instead of streaming every step into the chat; the full transcript stays in /tasks

**12 improvements**

* Improved `/usage` to say when a rate limit on usage data ends instead of "try again in a moment"
* Improved the lines shown when a mod written in the session loads, reloads or fails to load
* Improved artifacts with several views: when you ask for links to them, Claude now writes out each view's link and explains that the address bar stays the same as you switch views
* Improved cloud sessions: a new conversation's first turn no longer waits for the local (stdio) MCP servers of plugins synced from claude.ai, unless a server sets `alwaysLoad: true`
* Improved how a remote session recovers its status when the server refuses a status update that carried other session data
* Improved session file size in auto mode: the safety classifier's context is no longer stored with every request
* Improved the `claude -p` invalid-settings warning: a file that did not load lists only what stopped it, and long lists are capped per file
* Improved resume of large compacted sessions in SDK and headless mode: the first request after resuming is sent sooner
* Improved responsiveness and throughput when many subagents are running at the same time
* Improved memory use when sending requests in long or resumed conversations
* Self-hosted runner: Improved the error shown when the git host answers "not found" for a session's repository: it now names the repository and whom to ask
* Windows: Improved git command start-up with a standard Git for Windows install by running its git.exe directly instead of through its cmd launcher

**43 bug fixes**

* Fixed the organization policy not refreshing until the hourly check after approving an `ANTHROPIC_API_KEY` at startup or switching "Use custom API key" in `/config`
* Fixed sandboxed commands failing to start on Linux when a `sandbox.filesystem.denyRead` glob contains brackets that are not a character class, such as a `[user-id]` route folder
* Fixed `rm -r` of a mounted drive or a folder at its top level (`/Volumes`, `/media`, WSL's `/mnt/c`) not getting the safety prompt that `rm -rf /Applications` gets
* Fixed `CLAUDE_CODE_TRANSCRIPT_LOCAL_GC` dropping messages from the saved transcript when the disk filled up while the file was being trimmed
* Fixed a plugin keeping a headless run going past `--max-turns`, Stop, or ended input by spawning subagents or re-running a finished one
* Fixed a failed mod reload removing the tools and commands of the version that stays loaded, and its messages being wrong or silent about whether the previous version is still loaded
* Fixed a click on a mod's button being lost when buttons with the same label and no `key` were redrawn unchanged
* Fixed mod sharing in the built-in `plugin-authoring` skill stopping at the secret scan on machines with managed settings and on Team and Enterprise plans
* Fixed scheduled Cowork cloud sessions waiting five minutes again for each subagent whose WebFetch needed a URL approval that nobody was there to give
* Fixed Write results and rejected edits showing a file outside the working directory as `../../…`; they now show `~/…` or the full path
* Fixed a claude.ai Directory plugin's skills not running as commands when picked from the "/" menu in Cowork cloud sessions
* Fixed Remote Control permanently withholding a desktop conversation's history when a different account was signed in to the terminal
* Fixed Remote Control failing to start from Claude Desktop when DISABLE_TELEMETRY or DO_NOT_TRACK is set on a paid plan
* Fixed model switches, messages and interrupts waiting behind a context usage check in SDK and desktop sessions
* Fixed `context_management: Extra inputs are not permitted` errors behind LLM gateways; Claude Code now resends the request without that field
* Fixed OpenTelemetry settings delivered through server-managed settings being ignored for the whole session after signing in during first-run setup or the first start after /logout
* Fixed unsandboxed Bash commands in Claude Desktop Code tab sessions on macOS and Linux not seeing environment variables exported in shell startup files such as \~/.zshrc
* Fixed the Consumer Terms notice being skipped for a day or longer after a server error
* Fixed `/privacy-settings` offering choices that may not apply to you after a network or server error
* Fixed a "Context limit reached" or "Prompt is too long" error after stopping a turn while Claude Code was compacting a conversation the API had rejected as too long
* Fixed subagents sometimes forgetting their most recent work when they were messaged or resumed right after finishing
* Fixed `claude --help` text for `--tools`, `--resume`, `--debug`, `--json-schema`, `--disable-slash-commands`, `--system-prompt-snapshot` and `claude update` to match actual behavior
* Fixed `claude --worktree` removing the worktree and its branch without asking at exit when HEAD was detached or on another branch, which could lose commits
* Fixed resumed and cloud sessions sending Claude the whole skill list again each time plugins reloaded at startup
* Fixed an interrupt not ending a Read that waits on an idle pipe or device named like an image
* Fixed `/effort status`, `/effort ultracode` and the prompt's effort indicator showing a guessed effort level when `CLAUDE_CODE_EFFORT_LEVEL` is `auto` or `unset` and no level is sent
* Fixed a PreToolUse hook's deny reason being replaced by a timeout error when an Agent SDK callback hook on the same tool call timed out
* Fixed Bash and PowerShell deleting a large command's output file when it could not be copied to the session's tool-results folder, unless the disk is full
* Fixed notes typed into a multiple-choice question with previews being cut off with "…" in terminals under about 100 columns, hiding what was typed (anthropics/claude-code#82768)
* Fixed self-paced `/loop` wakeups scheduled at the 1-hour maximum firing just after the 1-hour prompt cache expired, so those wakeups no longer re-read the conversation uncached
* Fixed agent teams: approving a shutdown request from the main session no longer exits the whole CLI
* Fixed a skill's `once` hook also removing another skill's identical hook after it ran
* Fixed transcript mode's `{` and `}` landing the prompt on an inconsistent row, or off screen, instead of the transcript's first row
* Fixed `CLAUDE_CODE_AUTO_COMPACT_WINDOW=200k` silently setting a 100K window: the variable now accepts `k` and `M` suffixes like `--autocompact`, and warns when a value is out of range or ignored
* Fixed Ctrl+C in the agents view clearing a text selection without copying it when pressed before the mouse button was released
* \[VSCode] Fixed one cause of sessions failing to start with "Subprocess initialization did not complete within 60000ms": time a SessionStart command hook spends running no longer counts toward the limit, up to 10 minutes in total
* \[VSCode] Fixed a session closed while it was starting keeping its Claude Code process running until the start ended
* \[VSCode] Fixed a mod's drawings disappearing from a long-open panel until the next turn on machines that also run an older Claude Code
* \[VSCode] Fixed Past conversations hiding sessions when `claudeCode.claudeProcessWrapper` is set
* \[Cloud sessions] Fixed folders in the composer's @ list showing no name in cloud sessions, where picking one added only a space instead of a mention
* \[Claude Tag] Fixed Claude going silent in a thread when its channel becomes shared across Enterprise Grid workspaces mid-task; it now posts a one-time note to @-mention it in a new thread
* \[Claude Tag] Fixed `@Claude !fork` typed outside a thread getting no visible reply; Claude now shows you a private note saying to run it from inside a thread
* \[Code Review] Fixed pull requests opened within a minute or two of an admin turning on Code Review being silently skipped; they are now retried and reviewed

**2.1.303**

October 18, 2026

* Bug fixes and reliability improvements

**2.1.302**

October 16, 2026

**Added**

* Added `CLAUDE_CODE_AUTO_MODE_MODEL` to choose the model the client-side auto mode classifier uses; it does not change the model for server-side auto mode
* Added an `Idle compaction` row to `/config` for turning idle compaction off or back on; the notices shown after an idle compaction now say how to turn it off
* Added a notice to `/design-sync` and `/design-login` that standalone Claude Design (claude.ai/design) closes by December 14, 2026
* \[Cloud sessions] Added a banner on a routine's page that says why its last run didn't start, such as your organization reaching its limit on concurrent cloud sessions

**Changed**

* Changed `claude -p` and Agent SDK sessions with no permission mode to start in `default` mode on third-party providers, with telemetry off or on a fresh install; `--permission-mode auto` keeps auto
* Changed fork subagents (`subagent_type: "fork"`) to be on by default in `claude -p`, the Agent SDK, the desktop app and VS Code, as they already are in the terminal; `CLAUDE_CODE_FORK_SUBAGENT=0` turns them off, and `claude mcp serve` never offers them
* Changed the desktop app and VS Code to always run the main conversation's subagents in the background, as the terminal does, rather than let Claude choose; a subagent's own Agent calls in `claude -p`, the Agent SDK, the desktop app and VS Code now run in the foreground by default
* Changed the `← for agents` footer hint to hide 10 seconds after a session opens; the count of agents waiting on you still shows
* Changed where the Claude in Chrome instructions sit in the system prompt so that new conversations can read them from the shared prompt cache
* Changed prompt and agent hooks so that at most 12 of one event run at a time; the rest wait their turn
* Changed the message shown when your organization's policy turns off `/feedback`: it now points to GitHub issues instead of an organization admin
* \[Claude Tag] Changed Claude Tag admin settings to organize Claude's access into four tabs: Bundles, Connectors, Skills and plugins, and Channels
* \[Claude Tag] Changed the Roles page in organization settings to group the roles created for Claude Tag channel managers in a collapsed section below your organization's own roles

**7 improvements**

* Improved startup time with many plugins enabled: plugin command and agent files now take far fewer file system calls to load, most of all on Windows
* Improved auto mode with the server-side classifier: a conversation too long for the safety check is now compacted, instead of every checked tool call being denied
* Improved the message when a background session reopened from another folder has no LLM gateway: it now says why, instead of "Not logged in"
* \[Cloud sessions] Improved the error shown when a cloud session fails to start: it now says "Connection lost" or "Server error" instead of "Something went wrong"
* \[Claude Tag] Improved repository search in Claude Tag admin settings to cover up to 100 connected GitHub accounts and find private repositories past the first 5,000 of a GitHub App install
* \[Claude Tag] Improved Add place in Claude Tag admin settings to list a channel you type or paste right away, instead of only after your organization's full channel list has loaded
* \[Claude Tag] Improved Add > Domain on a workspace's or channel's page in Claude Tag admin settings to be available once that page loads, not only after every channel has loaded

**43 bug fixes**

* Fixed a "Prompt is too long" error when stopping a turn while the conversation was being compacted
* Fixed requests failing with "diagnostics: Extra inputs are not permitted" after switching to Vertex or Bedrock mid-session
* Fixed the Read tool loading an image file of any size, or a pipe or device named like an image, entirely into memory; image sources over 128 MB are now refused
* Fixed `/autocompact` and `/effort` saving to the wrong model when a gateway names Opus 4 or 4.1 with a prefix, such as `anthropic/claude-opus-4-1`
* Fixed a prompt cache miss when a tool added mid-session was loaded again through ToolSearch or after compaction
* Fixed `claude plugin` and other subcommands sometimes exiting before a queued settings or config write finished, which could lose the change or leave a `.tmp` file behind
* Fixed plugin marketplaces re-cloning on every refresh, and newly installed git plugins showing version "unknown", when git defaults to the reftable ref format
* Fixed the PowerShell tool not finding commands in a plugin's `bin/` folder, and reporting an error when a search that finds nothing (rg, grep, findstr, git grep) is piped into `Select-Object` or another formatting cmdlet
* Fixed Claude in the desktop app pointing you to claude.ai settings or `/mcp` to authorize or reconnect an MCP server where that option isn't available
* Fixed artifact publishes sometimes failing when Claude sent an empty list of edits, and Claude retrying an artifact update the wrong way after a newer version of the artifact turned it away
* Fixed `classifier_category` missing from OpenTelemetry `tool_decision` events for most auto mode classifier blocks, and new `tool_decision` attributes pushing out `tool_use_id`, `tool_source` and `tool_parameters` when `OTEL_LOGRECORD_ATTRIBUTE_COUNT_LIMIT` is low
* Fixed rows in the agents view staying blank after moving down a long list or folding a section
* Fixed `claude remote-control --help` not printing its usage and exiting when not signed in
* Fixed `/design consent` and `/design revoke` suggesting `/design-login` when they fail in a cloud session, where it isn't available; the message now points to claude.ai/design/settings
* Fixed MCP servers showing no tools, or every tool call failing, when the server negotiates protocol version 2026-07-28 but omits `resultType`, `ttlMs` or `cacheScope`
* Fixed prompt suggestions spending usage credits on models your plan pays for only with credits: they are now skipped after a reply billed to credits
* Fixed URLs written in backticks being clickable only on their first row when they wrap; the whole URL is now one link in terminals that support hyperlinks
* Fixed `claude plugin details <name>@builtin` suggesting `claude plugin list`, which never shows built-in plugins, when the plugin isn't found; it now points to `/plugin`
* Fixed an emoji that a link starts inside wrapping one column too wide, which hid it in question previews and turned tables into lists
* Fixed worktree isolation refusing to create or resume worktrees under git 2.56 or later when a stray `.git` file points at a directory that doesn't exist
* Fixed a cloud session's cost and usage restarting from zero after the session resumed in a new process
* Self-hosted runner: Fixed git fetches failing with "bad object refs/heads" in sessions that reuse a checkout stored in git's reftable format
* Windows: Fixed every file write being refused or asked about for projects on exFAT or FAT32 drives, including in sessions started with `--plugin-dir`
* \[VSCode] Fixed text after an unclosed code block in a list showing as plain text while a reply streams, then turning into code
* \[VSCode] Fixed MCP server sign-in from the panel opening a broken authorization page when the server URL contains a query string
* \[VSCode] Fixed the `@browser` banner saying "Browser connected" when no browser with the Claude extension can be reached
* \[Cloud sessions] Fixed "Rewind to here" failing on every message except the newest in cloud sessions; self-hosted runners need Claude Code v2.1.246 or later
* \[Cloud sessions] Fixed the pull request status bar in cloud sessions flipping a pull request with merge conflicts back to ready while GitHub rechecked it
* \[Cloud sessions] Fixed routine runs showing as Completed after their cloud session stopped unexpectedly, and as Cancelled when archived before they started, instead of failed
* \[Cloud sessions] Fixed the diff view in cloud sessions missing changes or failing to load after the session's GitHub repository was renamed or moved
* \[Cloud sessions] Fixed a scheduled routine run that failed partway being run again from the start an hour or more later, which could repeat work such as posting the same report twice
* \[Cloud sessions] Fixed an open cloud session sometimes not showing messages sent from another device until you reloaded the page or clicked away and back
* \[Remote Control] Fixed a subagent's pane spinning forever in a Remote Control session after your computer goes offline; it now says Remote Control is disconnected
* \[Claude Tag] Fixed "is thinking…" staying up under a mention in a Slack channel or DM after Claude answered it by editing one of its earlier messages
* \[Claude Tag] Fixed URLs in code blocks under a numbered or bulleted step of Claude's Slack replies being wrapped in angle brackets, which broke copied commands
* \[Claude Tag] Fixed HEIC, SVG, TIFF and BMP images attached in Slack never reaching Claude; they now arrive as files in its working files, like other file types
* \[Claude Tag] Fixed new channel managers losing access to Claude in Slack in organizations that restrict Claude Tag by role; the manager role now also grants Claude Tag in Slack
* \[Claude Tag] Fixed custom connectors whose MCP servers share one host showing as a single connector in Claude Tag admin settings; each server is now its own connector
* \[Claude Tag] Fixed Claude in Slack sometimes answering a direct message with "DMs are temporarily unavailable" and dropping it when a single Slack lookup stalled; it now retries first
* \[Claude Tag] Fixed direct messages with Claude on a Slack Enterprise Grid ignoring Slack's workspace dropdown; they now run under the connected workspace you last opened Claude in
* \[Claude Tag] Fixed Claude in Slack's notice for a channel's monthly spend limit saying a channel manager can raise it; it now names an organization owner and links the usage page
* \[Claude Tag] Fixed links in Claude's Slack replies absorbing the closing bold or italic marks, or full-width punctuation, right after them, which broke the link and the formatting
* \[Code Review] Fixed Code Review setup not resuming after you leave to connect GitHub; back in admin settings, it now reopens at the repository picker

**2.1.301**

October 15, 2026

**Added**

* Added `CLAUDE_CODE_RETRY_WATCHDOG_MAX_USAGE_LIMIT_WAIT_MS` so unattended retry mode (`CLAUDE_CODE_RETRY_WATCHDOG`) ends a request at a usage limit that resets too far away instead of waiting
* Added OpenTelemetry tracing guidance to the `claude-api` skill, including setting up trace destinations with the `ant` CLI
* Added the `%` motion to vim mode: jump to the matching bracket, alone or with d/c/y
* Added `rows` to a mod's `Input`: a text field of several lines in the terminal, where Enter submits and Shift+Enter or a backslash before Enter starts a new line
* Added `classifier_verdict` and `permission_mode` to OpenTelemetry `tool_decision` events, so auto mode classifier decisions can be told apart from permission rules
* Added `classifier_category` to OpenTelemetry `tool_decision` events, naming the built-in rule a classifier block matched, when `OTEL_LOG_TOOL_DETAILS=1`
* \[VSCode] Added LaTeX math rendering in Claude's responses, including `$$` and multi-line `\[ … \]` blocks and inline `$…$` and `\(…\)` math
* \[VSCode] Added a "Get more usage" link to the usage-limit banner for Pro and Max plans in the VS Code and JetBrains panels

**Changed**

* Changed a mod hook's `.catch` handler to run only when the hook throws or times out; events raised beneath the hook's own calls now skip that hook without asking its `.catch`
* Changed a mod's `$.env.set` to resolve with `{}` once the variable is set or unset, or with `{ deny }` saying why when the write is not made

**Improved**

* Improved switching to a model with a smaller context window: a conversation too long for the new model is now summarized by the previous model first
* Improved rendering performance while a long-running subagent works: its progress trail now updates incrementally instead of being reprocessed in full on every render
* Improved artifacts: pages Claude writes now paint the band above a sticky header, so scrolled text no longer shows there in the mobile apps
* Improved mods: in VS Code and the desktop and mobile apps, a tree drawn above the question dialog can now hold Markdown and up to 48 rows; the terminal keeps 12 plain rows

**37 bug fixes**

* Fixed quitting removing a worktree made by a `WorktreeCreate` hook without asking when it may hold unpushed commits
* Fixed the `fable` (and `best`) model alias erroring on the Anthropic API when the newest Fable model is not available to your organization: Claude Code now retries once on the previous Fable model
* Fixed a misleading "Please run /login" error when a full disk keeps the login from being refreshed; the error now names the disk and says to delete files
* Fixed Grep and Glob reporting no matches when the search program failed unexpectedly before returning any results; they now return an error saying the search failed
* Fixed workflow agents sometimes skipping their step, and the run still reporting success, after reading the harness note that their task text carries no user authority
* Fixed artifact updates being refused where a PreToolUse hook covers Edit or Write; Claude now edits the file and then republishes instead of changing it in the publish call
* Fixed skills and commands with very many or very long argument names stalling for seconds when invoked; only the first 64 names, each up to 64 characters, are now filled in
* Fixed skills, commands and hooks using very large amounts of memory when their arguments fill many placeholders
* Fixed stray characters such as `>0q` covering the folder trust prompt, and `>4m` before the shell prompt at exit, in terminals built on VTE older than 0.53 such as MATE Terminal on RHEL 8
* Fixed stray `GOK` text appearing in the prompt at startup in some versions of iTerm2
* Fixed switching to a model whose name contains `application-inference-profile` running your `awsAuthRefresh` command and delaying model-switch hooks when the provider is not Bedrock
* Fixed sign-in refresh timeouts and unexpected sign-outs after a short command such as `claude auth status` or `claude plugin list` exited in the middle of a token refresh
* Fixed a tool call cut off by a message sent mid-turn during its permission check being reported to the model as rejected by the user
* Fixed a case where switching to a model with a smaller context window could spend usage credits on a summary by the previous model without asking first
* Fixed conversations being compacted over and over, on a model you didn't pick, behind an LLM gateway whose responses name a different model than the one requested
* Fixed vim mode sometimes staying in INSERT after Escape on a slow or busy machine
* Fixed Esc discarding a typed AskUserQuestion answer in vim mode: the free-text field now supports vim NORMAL mode, and Esc cancels only from NORMAL
* Fixed the Read tool reading binary files such as .xlsm, .parquet, .epub and .heic as text
* Fixed a Markdown table with only a header row drawing nothing when too wide for the terminal, including in plans on the plan approval card
* Fixed the /claude-api skill saying CMEK external-key endpoints aren't available on Claude Platform on AWS
* Fixed skills no longer being listed to the model after using `/rewind`
* Fixed the compaction row in a resumed session offering ctrl+o for history that is not loaded; it now says where the earlier messages are saved, and also shows in fullscreen
* Fixed the "new task? /clear to save tokens" hint coming back right after you interrupt a response
* Fixed the permission prompt for a plugin or skill hook's `ask` decision not showing which plugin or skill the hook comes from
* Fixed `/diff` not noticing a conflicted cherry-pick or revert in reftable repositories when one of its git checks timed out or failed
* Fixed workflow scripts asking for permission or being refused when read, edited or re-run after a Bash `cd` in the same session
* Fixed dim text on the dark ANSI theme and 16-color terminals: faint inside filled boxes, not faint under selection and search highlights, and list descriptions dimmed like other secondary text
* Fixed a mod's `$.model.fork` returning `nothing-to-fork` when called before the first response of a new Claude Code process had finished, as in `claude -p` runs and cloud sessions
* Fullscreen mode: Fixed `/compact` and auto-compact briefly freezing the UI while the visible transcript is rebuilt
* Self-hosted runner: Fixed sessions started from Slack being unable to find or attach a repository when managed settings restrict MCP servers; use `deniedMcpServers` to keep those tools off
* Self-hosted runner: Fixed sessions being reported as having a deleted source branch, and not retried, when an unrelated setup or session failure quoted git's missing-ref wording
* Self-hosted runner: Fixed the log promising a retry of a failed or declined session release for a session that is ending; repeated failures now show a count
* Windows: Fixed stopped background PowerShell commands missing the closing `[killed]` line in their output file
* \[VSCode] Fixed a conversation that crashes or freezes the panel being reopened on every reload
* \[VSCode] Fixed the chat panel slowing down during long thinking: it no longer re-parses the whole thinking text on every update
* \[VSCode] Fixed diagnostics showing "\[object Object]" instead of the rule code (e.g. MD013) for some language servers
* \[VSCode] Fixed the native dictation audio module being loaded, to check microphone permission, where dictation is not offered (non-claude.ai sign-ins, remote windows)

**2.1.300**

October 14, 2026

**Added**

* Added `virtualText` to a mod's prompt decorations: text drawn in the prompt box that never enters the draft or the submitted prompt
* Added `cache_creation_5m_tokens` and `cache_creation_1h_tokens` to the OpenTelemetry `api_request` event, splitting cache writes by lifetime
* Added `$.ui.view({ agentId })` for mods: shows an agent's transcript in the main view when you ask, and `$.ui.view({})` goes back
* Added a `dir` prop on a mod's `Text` for right-to-left text: on Windows and in VS Code's terminal its rows read in that direction and sit flush right
* Added `/advisor` on Claude Platform on AWS; no advisor runs until you pick one with `/advisor`, `advisorModel` or `--advisor`, and `CLAUDE_CODE_DISABLE_ADVISOR_TOOL=1` turns it off
* Added OpenTelemetry GenAI semantic-convention attributes to trace spans, such as `gen_ai.provider.name`, `gen_ai.conversation.id`, `gen_ai.tool.name` and `error.type`
* Added support for rewriting a workflow agent's `prompt` and `model` in the `agent.spawn` mod hook, which could only refuse workflow agents before
* Added the `prompt.change` mod hook, raised when the prompt box's text changes without a typed edit: a recalled history entry, a clear, an undo, or a plugin's fill
* \[VSCode] Added the `claudeCode.attachSelection` setting to stop text selected in the editor from being added to your messages
* \[Claude Tag] Added support for Slack Connect channels: an Owner or Claude Tag admin can let Claude in Slack answer in channels shared with another organization; it's off by default
* \[Claude Tag] Added a private Allow once / Deny card in Slack threads for connector actions that need your approval, so Claude asks instead of refusing; others only see that it's waiting on you
* \[Claude Tag] Added support for Slack voice clips in Claude in Slack: Claude reads Slack's transcript of a clip when Slack has one

**Changed**

* Changed `CLAUDE_CODE_PROVIDER_MANAGED_BY_HOST` sessions to ignore CA-bundle, tool-proxy, git TLS and git config variables like `SSL_CERT_FILE` in settings; under Claude Desktop, only in project settings
* Changed exit to force-kill background commands still running 1.5 seconds after being asked to stop; in fullscreen mode they could previously be left running
* Changed Claude Desktop's Code tab to apply managed settings when `forceLoginGatewayUrl` names an Anthropic-operated gateway that serves the session's hostname; that gateway must be reachable at start
* Changed `claude gateway` to stop at start, naming the key, on a `desktop:` policy key that Claude Desktop cannot use from a gateway, where it earlier started with a warning
* Changed large requests to api.anthropic.com to use gzip compression even when telemetry is disabled; set `CLAUDE_CODE_GZIP_REQUEST_BODIES=0` to turn it off
* Changed the `claude-api` skill to leave Managed Agents sessions in place unless you ask to archive or delete them
* Changed background sessions to resume a carried workflow through the Workflow tool's approval instead of running it from the handoff file
* Changed local session transcripts to also record each API request's system prompt, tools and parameters, so a transcript you choose to share can reproduce a request exactly
* Changed the `/sandbox` mode options to read "Sandbox commands" instead of "Sandbox BashTool"
* Changed `PermissionRequest` hooks in Cowork cloud sessions: a `setMode` update in a hook's allow is now ignored; the rest of the approval still applies
* Changed hooks: `updatedInput` from PreToolUse and PermissionRequest hooks is now validated like Claude's own input: unknown keys are dropped, and input the tool rejects denies the call
* Removed the `--sandbox` and `--no-sandbox` flags from `claude remote-control`, which had no effect; passing either now exits with an error. Set `sandbox.enabled` in settings to sandbox sessions
* \[Claude Tag] Changed access bundles an admin attached to a Slack channel to keep applying once the channel becomes a Slack Connect channel, with no need to remove and re-attach them

**Improved**

* Improved WebFetch in Cowork cloud sessions to tell Claude that a page failed moments ago instead of fetching it again
* Improved mod sharing in the built-in `plugin-authoring` skill: Claude scans a mod's files for keys before opening them, and asks before scanning a folder outside the project
* Improved the note Claude 3 models get about an @-mentioned PDF, so they less often answer without reading it
* Improved artifact updates: Claude now applies a small change and republishes the artifact in one call, and makes larger edits and republishes within a single response

**59 bug fixes**

* Fixed cloud sessions telling Claude that an organization policy blocked a host when the session's own network settings did
* Fixed `/autocompact` warning about high token usage when you choose a smaller auto-compact window
* Fixed SessionEnd hooks sometimes not running when you exit while a background command is still running
* Fixed `claude --help` naming a removed tool in its description of `--restricted`
* Fixed `claude agents` not refreshing any pull request's status when the data for one of them came back incomplete
* Fixed Claude being told a background agent was lost, not resumable, after a cloud session's container was replaced, when the agent had already been resumed once
* Fixed subagents you had typed messages to disappearing from `/tasks` shortly after finishing, leaving no way back to the conversation
* Fixed a completed parent agent dropping off the breadcrumb (its child shown re-rooted at top level) while you were viewing the child
* Fixed the agents view taking a typed word such as "up", "down" or "escape" for that key when input arrived in a burst, which could move the peek mid-reply or clear a draft
* Fixed automatic tool search (`ENABLE_TOOL_SEARCH=auto`) turning off part-way through a conversation, for example while MCP servers reconnect after a resume
* Fixed a login refused by `forceLoginOrgUUID` leaving the refused organization's token stored, or live after `/login`
* Fixed the diff view in Claude Desktop and Remote Control sessions not noticing a conflicted cherry-pick or revert in reftable repositories
* Fixed the Artifact tool's verbose and ctrl+o line reading `Artifact("(unprintable path)")` while a call's input arrives; its row now shows "Waiting…" and "Running…" as Bash's does
* Fixed the first transcript entry written after resuming a session being lost when a crash had cut the transcript's last line short
* Fixed `/branch` dropping messages, and `claude purge` skipping subfolder projects, when they contain a Unicode line or paragraph separator (U+2028, U+2029)
* Fixed plugin `WorktreeCreate` and `WorktreeRemove` hooks not running when Claude Code starts with `--worktree` (not yet with `--tmux`)
* Fixed OpenTelemetry `tool_result` events missing `git_commit_id` after `git commit -q` in repositories using reftable ref storage
* Fixed a prompt that a mod's `prompt.submit` hook rewrote or dropped still being recorded as typed in the OpenTelemetry `user_prompt` event and interaction span, and in session title requests
* Fixed a note meant for Claude about mod hot-reloading appearing in the transcript as if you had typed it
* Fixed agent hooks ignoring their `model`: aliases like `haiku` now resolve, a subagent's model no longer overrides it, and an unavailable model falls back to the caller's instead of allowing the action
* Fixed `--worktree` sessions sometimes starting from the wrong commit when a tag or branch was named like a commit ID, and their starting git status naming a branch other than the new worktree's
* Fixed the branch showing as ".invalid" and `--worktree` failing to reopen a worktree in repositories using git's reftable ref storage
* Fixed Claude naming files in the session scratchpad by a bare filename or relative path instead of their full path
* Fixed `claude remote-control` servers giving up on renewing their connection after a brief sign-in error, such as a locked keychain; they now retry, and warn when you need to run `claude /login`
* Fixed `--worktree` failing in a worktree of a bare repository when origin's default branch can't be fetched; the fallback base is now the current checkout's HEAD, not the main repository's
* Fixed starting Claude Code in a VS Code, Cursor or Devin Desktop integrated terminal launching the editor's command-line tool twice to check for the extension; it now launches it once
* Fixed a mod's `prompt.edit` hook not being raised for a newline entered with the `chat:newline` keybinding (Ctrl+J, or a rebound Enter)
* Fixed a conversation failing on every turn with a 400 error when the API rejected an MCP tool's input schema; Claude Code now sends that tool without parameters for the rest of the conversation
* Fixed resuming a headless or Agent SDK session losing the recent messages a compaction had kept, when the compaction followed a reply cut at the output token limit (compactions from this version on)
* Fixed Claude not being told about an MCP server's tools and instructions until its next tool call, when the server finished connecting after a compaction
* Fixed Remote Control sessions being marked stopped while still running, on a computer serving several sessions at once
* Fixed resuming a headless or Agent SDK session losing its compaction summary or bringing back pre-compaction history, when the compaction followed a retried or unfinished reply in the same turn
* Fixed Claude polling a background command's output file or sleeping while it runs
* Fixed feature flags and staged rollouts staying stale behind a TLS-inspecting proxy whose certificate is trusted only through the OS certificate store
* Fixed `claude daemon stop --any` printing "stopped" while a stuck background service kept running: it now waits, force-kills the service, and says so with exit 1 if it is still there
* Fixed `claude daemon stop` exiting with no output, and leaving sessions listed as running, when telemetry is turned off
* Fixed Write, Edit and NotebookEdit in Cowork cloud sessions reporting success for a path on your own computer, where the file never arrived
* Fixed Claude searching for deferred tools already loaded earlier in the conversation when a session resumes a history that never listed them
* Fixed secondary (dim) text looking the same as normal text under the dark ANSI theme and on 16-color terminals
* Fixed cloud sessions hanging 5 minutes per turn when the organization's policy can't be read; the turn now ends promptly and says why
* Fixed a cloud session sometimes running an already answered message a second time after the session restarted during a long reply
* Self-hosted runner: Fixed the runner and orchestrator freezing (no polls, `/healthz` or `SIGTERM` shutdown) while nobody reads their output; logs keep the latest 256 KiB and count drops (not on Windows)
* \[VSCode] Fixed fast mode staying on after usage credits ran out, which made each request be refused and re-sent; it now turns off until you turn it back on, with an error notice
* \[VSCode] Fixed the Thinking toggle switching to Off on models that always think; the toggle is no longer shown for those models
* \[VSCode] Fixed "Edit prompt" on a flagged message opening the file or command menu over the restored prompt; Enter now sends it as written
* \[VSCode] Fixed Shift+dragging a file onto the prompt on Windows inserting an unreadable `/c:/…` path instead of a mention relative to the working directory
* \[VSCode] Fixed changes to VS Code's chat font size settings needing a window reload or being undone by a theme change; diffs and the plan preview now follow them too
* \[VSCode] Fixed "Resume session" and tabs restored after a reload opening an empty new conversation instead of one that had moved into a git worktree
* \[VSCode] Fixed ↑ then Enter on a recalled slash command running it without its arguments; the command and file menus no longer open over a recalled prompt until you edit it
* \[VSCode] Fixed Shift+dragging a file from the Explorer or an editor tab onto the prompt inserting nothing in WSL, SSH and Dev Container windows
* \[VSCode] Fixed Ctrl+Alt+F toggling Focus view instead of opening Find in the Explorer, other tree views, or the Debug Console on Windows and Linux
* \[VSCode] Fixed the check for sessions open in other windows or terminals creating extra processes on macOS: it now starts `/bin/ps` directly instead of searching PATH for `ps` on every check
* \[VSCode] Windows: Fixed a conversation showing "still open somewhere else" after a crash or power loss, when Windows had since restarted and given the old process ID to another program
* \[Cloud sessions] Fixed "Allow for this task" missing from Cowork's approval prompts for connector tools where an organization turns off "Always allow" (regression in 2.1.292)
* \[Cloud sessions] Fixed most commands in the / menu losing their descriptions in cloud sessions once you sent a second message
* \[Remote Control] Fixed the diff view in Remote Control sessions on claude.ai and the desktop app showing deleted and renamed files as modified; requires Claude Code v2.1.296 or later on your machine
* \[Claude Tag] Fixed Claude in Slack not answering another app that tags it in a thread under a message Claude itself posted to the channel
* \[Code Review] Fixed Code Review ignoring `@claude review` comments from people with write access whose GitHub organization membership is private; their comments now start a review
* \[Code Review] Fixed Code Review's "paused for this repository" comment sending admins to Code Review settings; it now says who can fix it and links the Git providers page

**2.1.299**

October 14, 2026

**Added**

* Added `CLAUDE_CODE_DISABLE_FILE_MENTIONS` environment variable: Claude gets the paths of `@` file mentions to read with its file tools, not the files' contents
* Added idle compaction in the terminal: a 200K+ token conversation left idle for about 54 minutes is compacted before its one-hour prompt cache expires, so your next message doesn't reprocess it all
* Added `CLAUDE_CODE_IDLE_COMPACT_MIN_TOKENS` to change idle compaction's 200K-token minimum; `"idleCompaction": false` in settings.json turns it off. Both need v2.1.290 or later
* Added `$.prompt.media` so a `prompt.submit` hook of a mod installed by managed settings can read the bytes of an image or document attached to the prompt
* Added `$.session.identity()` for mods installed by managed settings: how the session is signed in, and its organization and email when managed `forceLoginOrgUUID` lists that organization
* Added `size`, `weight`, `mono` and `tabular` to a mod's `Text` and named spacing steps (`xs` to `xl`) to its `Box`; `bold` is deprecated in favor of `weight`
* Added `--shutdown-drain-sec` to `claude self-hosted-runner orchestrator`: on SIGTERM it stops polling and gives the poll in flight and running spawn hooks up to that many seconds to finish
* Added the skill's frontmatter, source, plugin name and file path to what a mod's `skill.prompt` hook receives
* Added `/effort` and `/fast` in agent view to set what new sessions start with; a bare `/model`, `/effort` or `/fast` there now opens a picker
* Added a "safe mode" line to the agents view peek panel for background sessions started with `--safe-mode`
* Added a one-time note when plan mode won't ask before most edits or commands because bypass permissions is available
* Added `--disallow-tools` and a `disallowed_tools` case field to `claude plugin eval` to keep specific built-in tools, such as Agent, out of eval runs
* Added support for turning off the attribution block in Claude Desktop's Code tab: set `CLAUDE_CODE_ATTRIBUTION_HEADER=0` in the `env` of a Claude apps gateway's `code` policy
* Added a field to the attribution block in Claude Code sessions behind a Claude apps gateway; remove the block with `CLAUDE_CODE_ATTRIBUTION_HEADER=0`
* Added a `queue` door to the `session.append` mod hook, so a mod can make the transcript's queue records differ from the prompt as sent
* Added a note in `/plugin` and `claude plugin validate` naming a mod's hooks that are skipped where an organization manages Claude Code
* Added `/usage` warnings for max effort, workflows, always-on context and large tool results
* \[Claude Tag] Added the ability for Claude in Slack to delete a canvas it created in a channel when someone asks it to

**Changed**

* Changed plugin hooks and workflow scripts to refuse values they hand back that nest deeper than 28,000 levels, with an error naming the limit (workflow scripts allowed 100,000)
* Changed actions a plugin hook can block to be refused, not let through, when the hook cannot be handed them or cannot hand back its answer; a tool that already ran has its result withheld
* Changed requests to claude.ai's connector proxy and to Anthropic-hosted MCP servers to no longer follow HTTP redirects; redirects by a connector's own server are unaffected
* Changed MCP requests in cloud and self-hosted runner sessions to no longer follow HTTP redirects from the session's MCP proxy
* Changed skill and command loading: one whose file or folder name has hidden, direction-changing or blank-like characters, `<` or `>` is no longer offered until renamed; such a `name:` is ignored
* Changed `ui.render` trees in `claude plugin test`: each mod's Box or Text root now carries `part: { plugin }` naming the mod, so exact-tree assertions must include it
* Changed WebFetch page reads to pick their effort as web searches do: the caller's level on the caller's own model, otherwise the level settings give the small model
* Changed `claude plugin test` to fail a call to a mod's served `$` method that has not answered within ten seconds, as a session does
* Changed MCP allow rules to reach only the server they name: `mcp__a` no longer allows a server named `a__b` or `a_`; write `mcp__<server>__*` with the server's whole normalized name
* Changed agent `tools:` lists to take only the named MCP server's tools; list a server whose name contains `__` as `mcp__<whole name>__*`
* Changed Claude in Chrome in Cowork cloud sessions outside auto mode: an approved-site action the safety classifier flags now asks you instead of being refused, unless managed settings apply
* Changed cloud session and Remote Control MCP connectors to negotiate MCP protocol version 2026-07-28 by default on installs that fetch no flags; `MCP_PROTOCOL_NEGOTIATION=legacy` opts out
* Changed MCP tool descriptions and server instructions from Anthropic's first-party MCP servers at `api.anthropic.com` to reach Claude in full instead of being cut at 4,096 characters
* Changed auto mode in Cowork cloud sessions: a `PermissionRequest` hook can no longer approve shell commands or subagents; those prompts wait or are denied
* Changed the resume command printed at exit: it names the session by its ID and no longer by its name, so that nothing in a session name can run when the line is pasted
* Changed the resume command printed at exit of a worktree session: it uses `-w` and `-r` if the long flags do not fit the terminal. If neither fits a kept worktree, rows above it say where to run it
* Changed `/btw` side questions in non-interactive sessions to return a timeout error when still unanswered after 11 minutes
* Changed `UserPromptSubmit` hooks to run before a skill or custom slash command expands, so a hook that blocks the prompt now also stops its embedded shell commands
* Changed a skill's own front-matter `UserPromptSubmit` hook to first run on the prompt after the one that invokes the skill
* Changed the `turn.start` mod hook to also hear subagents' and teammates' turns, not only the main loop's; tell them apart by `e.agentId` (absent on the main loop)
* Changed the errors shown when `/ultrareview` can't upload a repository to stop suggesting `git add .`, which could stage or commit untracked files such as `.env`
* Changed the cyber safeguard notice to no longer ask people to apply to the Cyber Verification Program
* \[Cloud sessions] Changed deleting a self-hosted environment to turn off its routines right away, with the reason shown on each routine, instead of leaving their runs to fail
* \[Claude Tag] Changed how Claude in Slack corrects a message it got wrong: it edits the message in place and adds a short "Edited" note instead of striking through the old text
* \[Claude Tag] Changed Claude in Slack to join channels with more than 100 members quietly, with no intro message

**16 improvements**

* Self-hosted runner: Improved what `setup` and `doctor` say when the runner's machine has no git credentials
* Improved the error shown when a cloud session is refused because your claude.ai login was rejected or has expired: it now tells you to sign in again with `claude auth login`
* Improved enforcement of managed permission rules, managed hooks and organization MCP tool names against user-installed mods
* Improved memory and disk use when PDFs are @-mentioned: their bytes are no longer kept in the session transcript
* Improved sandboxed Bash on Linux: Esc and Ctrl-C now work while wildcard read rules are being expanded for a command
* Improved the startup warning for an unrecognized model ID: it is now one short line under the welcome banner with a docs link, instead of a long raw message
* Improved the plugin-authoring skill's steps for sharing a mod: Claude asks public or private and checks the files before creating a GitHub repository
* Improved the Skill tool's "Unknown skill" error to suggest a skill's listed name when Claude wrongly adds the `anthropic-skills:` prefix to it
* Improved `/reload-skills` to say it re-sends the full skill list to Claude, which is how to get skills back after compaction
* Improved the error shown when a worktree cannot be created because its base commit does not resolve: it now says how the lookup ended and the likely reasons, such as a repository without a commit
* Improved the error for creating a worktree at a bare-repository layout's root: it now explains the layout instead of an unrelated git error
* Improved artifact watching: a local session can now watch up to 25 published artifacts at once, up from 10
* Improved background agent notifications: they now say when an agent is only waiting on its own background work, got a message too late for its result, or was stopped by a usage limit
* \[VSCode] Improved startup time in workspaces without a Python environment by starting Claude while the Python extension loads
* \[VSCode] Improved startup: the model picker and slash command menu now fill in right away in a new window on a folder you've opened before
* \[Cloud sessions] Improved the deploy command shown when you create a self-hosted environment or environment key: it shows in full, wraps between arguments, and has a visible copy button

**131 bug fixes**

* Fixed the error for a denied cloud session, which could point to the wrong organization when a key from `apiKeyHelper` was in use
* Fixed sessions on a gateway-specific model name behind a custom `ANTHROPIC_BASE_URL` ending with "Prompt is too long · automatic compaction failed" near 200K tokens instead of sending the request
* Fixed a mod that submits a prompt at the end of every turn keeping a headless run going past `--max-turns`, `--max-budget-usd`, an interrupt, or the end of the host's conversation
* Fixed cloud sessions sometimes showing the model's follow-up text after a tool group's one-line label
* Fixed the Write and Edit tools creating a mod in a session's mods folder without asking in accept-edits mode when the config directory's path has no `.claude` in it
* Fixed installed mods that kept running in an open session after being turned off remotely; they now unload between turns
* Fixed Edit and Retry in Cowork and claude.ai cloud sessions failing on a message stopped while its `UserPromptSubmit` or mod `prompt.submit` hooks were still running (regression in 2.1.296)
* Fixed an agent teammate started without a description keeping part of a credential from its prompt in the task description shown for it
* Fixed the claude.ai view of a Remote Control or cloud session freezing when a large batch of events could not finish uploading over a slow connection
* Fixed a sandboxed shell command being able to write into a `--plugin-dir` folder, whose code Claude Code reloads and runs outside the sandbox
* Fixed memory growth under heavy debug logging (`--debug`, `--debug-file`), and a hang on exit when the debug log is on a disk or network mount that stops accepting writes
* Fixed memory growing without bound when debug output goes to stderr and the parent process stops reading it
* Fixed rm prompts on shell `-c` scripts that don't run `rm`. An rm built at run time in a script Claude Code can't read no longer prompts unless `CLAUDE_CODE_STRICT_INLINE_SHELL_RM_PROMPT=1`
* Fixed double-clicking a word in an expanded transcript row in fullscreen mode collapsing the row instead of selecting the word
* Fixed `claude mcp list`, `claude doctor` and `/status` reporting an empty `.mcp.json` as invalid
* Fixed `/btw` jumping the transcript to the bottom when asked while scrolled up in fullscreen
* Fixed sandboxed commands failing on WSL2 with `bwrap: Can't mkdir /mnt/c/Program Files/ClaudeCode` when the sandbox can write to the Windows drive
* Fixed scheduled wakeups (ScheduleWakeup) not firing while a background task was running in Agent SDK, IDE and `claude remote-control` sessions
* Fixed a mod's `prompt.submit` rewrite being silently dropped, sending the prompt as typed, for some prompts with a pasted image or an image that can't be read
* Fixed a Remote Control prompt being lost when another queued prompt in the same batch failed to deliver
* Fixed a Remote Control prompt that had passed its hooks being dropped from prompt history when Stop interrupted the next queued prompt's hook
* Fixed sign-in, MCP servers and project trust appearing lost on Linux after a sandboxed command left an empty `.config.json` in the config directory
* Fixed `/sandbox` reporting success when its setting could not be saved because the project folder is not writable; it now says nothing changed and why
* Fixed SDK and headless sessions staying in auto mode after the host switched to a model that doesn't support auto mode
* Fixed MCP servers named `constructor` or `prototype` in an MCP config never being connected
* Fixed tools of an MCP server named `constructor` or `toString` asking for permission in auto mode and bypass permissions mode
* Fixed a spurious "synced\[0] commands path not found" plugin error at startup when another Claude Code process had just updated a claude.ai-synced plugin
* Fixed the Artifact tool advising a retry when a publish that requests connectors or other access was refused by the server or a proxy (HTTP 403); it now says so and what to tell the user
* Fixed Cowork cloud sessions staying on an old account plugin after a plugin reload that timed out or a restart that reused a recent sync
* Fixed document blocks being dropped from your own message sent while Claude is working
* Fixed Claude in Chrome asking for permission while no browser is connected; it now says the extension is not connected
* Fixed the fullscreen "Update installed" notice being hidden behind the idle "/clear to save tokens" hint; it now shows beside the hint
* Fixed a mod hook, with or without a `.catch`, being run again without end when it waits on another mod's noun that does its work outside the call
* Fixed the Claude apps gateway serving models that a policy's `availableModelsMatch: exact` or `deniedModels` blocks; it now answers 400 and leaves them out of its model lists
* Fixed the server-managed settings request to Anthropic carrying a third-party gateway's API key when a managed settings file sets `ANTHROPIC_BASE_URL`
* Fixed streams through a custom `ANTHROPIC_BASE_URL` being aborted after 180 seconds with no data arriving; they now wait 300 seconds, whether or not feature flags are loaded
* Fixed a mod's `tool.describe` or `prompt.section` answer that changed after `$.ui.invalidate` never reaching Claude; the new answer is now sent on the next turn
* Fixed a settings file being ignored when `enabledMcpjsonServers` or `disabledMcpjsonServers` held a single server name (letters, digits, - or \_) as a plain string
* Fixed `claude plugin test` pausing a hook's time budget while a served `$` method it had called kept making `$` calls after answering
* Fixed high memory use after resuming a cloud or Remote Control session that had run many subagents
* Fixed plugin hooks being skipped when they pass a very deeply nested tool input or message on with next()
* Fixed a value a mod's hook passes to `next()`, returns, or sends to a `$` method being refused whole when one of its getters throws a `RangeError`; now only that key is refused
* Fixed `/usage`, the approaching-limit warning (terminal and VS Code) and the status line sometimes showing more than 100% used (anthropics/claude-code#92238)
* Fixed wrapped text mixing CJK or emoji with Latin words losing its last line or leaving a blank row at some terminal widths
* Fixed a cloud session sometimes ignoring the answer to a permission prompt or a question when the answer was given while the session's worker was being replaced
* Fixed bold, italic and other nested text styles running over table borders or being lost on wrapped rows
* Fixed Cowork cloud sessions running the old version of an account plugin changed, removed or disabled from another device until the session restarted
* Fixed deny and ask rules for an MCP server (`mcp__<server>`) not applying when the server's normalized name contains a double underscore
* Fixed long conversations losing newly attached images on every turn after one oversized image was refused by the API
* Fixed the `plugin_loaded` telemetry event reporting `has_hooks` as false for plugins whose hooks are a hooks module, built-in plugins included
* Fixed images attached while Claude is working (VS Code, desktop app, SDK) being sent at full size, which led to repeated image errors in long conversations
* Fixed the image coordinate hint being missing or slightly off for large near-square images on newer models
* Fixed feature flag, startup, fast mode, profile and feedback requests to Anthropic carrying the API key configured for a third-party gateway (`ANTHROPIC_BASE_URL`); Anthropic API keys are still sent
* Fixed a mod's hot reload ignoring a fix saved right after a failed reload; saving a mod file without changing it no longer reloads the mod
* Fixed mods loaded from source files being refused when a hook hands `$` to a function declaration imported from another file of the mod
* Fixed a regression in 2.1.296 where cloud and headless sessions could run an approved tool call twice if a new message arrived as the session resumed after a restart
* Fixed scheduled tasks being announced for the wrong minute: the scheduling tools now report each job's actual next run time
* Fixed mods' hooks being handed values with `__proto__` keys silently removed, which could skip a `tool.check` guard on a tool call another mod made
* Fixed `claude -p` saying nothing when a settings file fails validation: text-output runs now list the file and the invalid entry on stderr
* Fixed long pastes in terminals without bracketed paste losing all text after an invisible control character, such as a mis-decoded curly quote
* Fixed managed settings and organization policy not being fetched when the stored login's plan was changed locally on machines whose MDM or managed-settings file sets `forceLoginOrgUUID`
* Fixed MCP connections over HTTP hanging for 30 seconds and failing when a server never ends the body of its reply to a notification (anthropics/claude-code#99014)
* Fixed MCP servers added to a running headless or SDK session being connected before some policy checks ran; a blocked server is now reported as failed without being contacted
* Fixed `claude mcp list`, `claude mcp get` and subagent MCP servers starting a server that a policy check blocks; it is now reported as blocked without being started
* Fixed `/reload-plugins` not loading a plugin installed from another terminal a moment earlier
* Fixed blank rows appearing under CJK and emoji text squeezed into a one-cell column, as in a very narrow terminal
* Fixed text cut in the middle beside wide characters leaving a cell unused or being cut twice, and an emoji vanishing where a color changed inside it
* Fixed bare mode notices in background sessions telling you to restart without `--bare`, which keeps the mode; they now name `/stop` and `claude --resume`, as safe mode ones do
* Fixed `←` not saying why it stayed put over a queued message while Remote Control is on
* Fixed `$.http.fetch` in mods refusing a `304`, `204` or `205` response that declares a `Content-Length` over the 4 MiB body limit
* Fixed `/config` push notification toggles sending your account the previous setting instead of the one you just chose
* Fixed a cloud session leaving a reply unfinished when its worker was replaced just after the reply hit the output token limit
* Fixed Read failing on PDF page ranges in remote sessions on Linux that run without elevated privileges
* Fixed Enter answering a question or permission prompt that had been held back while you typed an unsent message
* Fixed a file attached to a message in a remote session being left out when its download stalled part way; the download is now tried again
* Fixed queued prompts sent as content blocks over `--input-format stream-json` running together without a line break when merged into one turn
* Fixed self-hosted runner sessions shutting down MCP servers added through an `--exec-path` wrapper's own `--mcp-config` when connectors change mid-session
* Fixed `claude plugin eval` passing runs that the API refused: a run that ends on an API error now scores 0 without grading and makes the suite exit 1
* Fixed permission prompts cutting off or wrapping too early when the reason text contains keycap or joined emoji
* Fixed `forceLoginOrgUUID` and `forceLoginMethod` from MDM or the managed-settings file being hidden or replaced by server-managed settings
* Fixed `--bare` sessions leaving out an MCP server named `constructor` or `prototype` that `--channels` asked for
* Fixed resuming a conversation from before `/clear` reattaching to the Remote Control session of the conversation after it
* Fixed a prompt starting with `/`, sent with the Agent SDK's `verbatimPrompts` option, running as a slash command when `CLAUDE_CODE_RESUME_INTERRUPTED_TURN` re-ran it after a restart
* Fixed background sessions started with `--safe-mode` silently leaving safe mode when the session was woken or restarted
* Fixed scheduled tasks and loops firing again after every turn, or firing early, during the repeated hour when daylight saving time ends
* Fixed the diff view listing a new file whose name begins or ends with a space under the wrong name
* Fixed MCP tool calls in headless and SDK sessions sometimes failing or running twice when a background reconnect closed the connection they were running on
* Fixed `/btw` side questions in non-interactive sessions not being cancelled when the session ends, and running a second time when the same request arrived again mid-run
* Fixed sandboxed commands on macOS being able to read or write a denied path by its real location when the denied path passes through a symlink
* Fixed sandbox `denyRead` and `allowRead` globs with braces, parentheses or backslashes in a folder's name being read differently by Claude Code's settings checks than by the sandbox
* Fixed sandbox glob `allowRead` and `allowWrite` entries not being re-checked when the directory they start from is replaced by a symlink
* Fixed worktree-isolated sessions accepting some awk programs the isolation guard should refuse
* Fixed `claude mcp add <name> -- <command> --background` being started as a background session
* Fixed a prompt or reply of `--bg` or `--background` to a background session being taken for the flag, which could start new sessions over and over instead of delivering it
* Fixed a custom slash command's embedded shell line running twice when a newer message interrupted the command while its prompt was being checked
* Fixed `--worktree` sessions leaving a folder behind in `.git/worktrees` in repositories using git's reftable ref storage
* Fixed `claude self-hosted-runner` sessions using Anthropic-managed git showing tracked files as staged deletions when starting in a reused clone whose remote is still empty
* Fixed Ultracode not being announced to scheduled tasks and other delivered headless turns when `ultracode` is on in settings
* Fixed MCP OAuth sign-in, token refresh and sign-out not sending configured `headers`/`headersHelper` values, which broke servers behind an authenticating proxy
* Fixed the Artifact tool reporting a spurious one-line difference against the live page, and refusing the publish, when a large page with a line break after `<head>` is published again unchanged
* Fixed `$.ui.open` reporting a mod's pane as placed in sessions where no surface draws it, such as Claude Code for VS Code and `claude -p`
* Fixed the `agent.spawn` mod hook not running when a finished subagent or a killed teammate is resumed: the hook's event now carries `resume`, and a mod can refuse it
* Fixed `claude plugin validate` rejecting a mod's `$.state` references when `plugin.json` has no `types` key and the contract is at `./types/index.d.ts`
* Fixed a mod's `dimColor` text looking the same as plain text under the dark ANSI theme and on 16-color terminals
* Fixed plan mode running a write (an MCP tool's, a file's, a shell command's) that a `PreToolUse` hook or a mod's `tool.check` hook allowed
* Fixed background subagents in auto mode sometimes sending their final report twice, once as the result and once as a message
* Fixed `SendMessage` not finding a subagent by name after the CLI restarted and resumed the session (names given before the last compaction still need the agent ID)
* Fixed replies cut off at the output token limit ending the turn silently, with no retry or error, after a request fell back to non-streaming mode
* Fixed Read garbling UTF-16LE files with a byte-order mark, and Write dropping byte-order marks or silently converting Windows-1252, Shift-JIS, GBK or UTF-16BE files to UTF-8 (now refused)
* Fixed cloud sessions sometimes leaving a message unanswered when the worker was replaced right after a compaction
* Fixed cloud sessions and `CLAUDE_CODE_RESUME_INTERRUPTED_TURN` sometimes answering a finished turn again after a restart, when a tool ended the turn and a skill loaded in the same step
* Fixed photos sent over Remote Control being dropped when their copy could not be saved on your computer; Claude now still sees the photo
* Fixed files sent over Remote Control sometimes not arriving in long-running sessions
* Fixed files of 30 to 35 MiB sent over Remote Control or to a cloud session not arriving
* Fixed a user-installed mod's `$.env.set` changing the environment or shell prefix that command hooks from managed settings start with
* Windows: Fixed the process-liveness check leaving orphaned PowerShell processes behind on busy machines until memory ran out
* Windows: Fixed PreToolUse and PermissionRequest hooks that set no shell failing open when Git for Windows isn't installed; a guard that fails now blocks the call
* Windows: Fixed Bash commands failing with "command not found" for a whole session when Git Bash did not report its PATH at startup
* Self-hosted runner: Fixed sessions that wrote output before their first turn being left with no release timer, ignoring `--retire-at` and delaying shutdown
* \[VSCode] Fixed an unsent prompt and its attachments being lost when switching to another session and back
* \[VSCode] Fixed unused blank chats keeping a background Claude process running after starting a new conversation
* \[VSCode] Fixed the mic button showing an internal error message when you are signed out of claude.ai; it now offers to sign you in
* \[Cloud sessions] Fixed a memory spike that could crash a session when many of its existing output files were re-sent to it at once
* \[Cloud sessions] Fixed saving an edited routine silently moving it to a different environment when its own had been deleted or wasn't in the list; the routine now keeps its environment
* \[Cloud sessions] Fixed Sessions search in a self-hosted environment's admin details finding nothing when you paste the session ID from a session's link
* \[Cloud sessions] Fixed the Sessions and Runners lists in a self-hosted environment's admin details saying the list is empty when a search just has no matches
* \[Remote Control] Fixed Remote Control sessions whose computer can't be reached still appearing to send your messages; your text now stays in the box and Send is off until it reconnects
* \[Claude Tag] Fixed Claude in Slack staying silent on untagged posts that a channel's own instructions tell it to answer, such as posts that tag someone else, in channels with guests
* \[Claude Tag] Fixed Claude in Slack reporting a reply to another channel's thread as posted when it isn't a member there; it now says the reply wasn't delivered and how to fix that
* \[Claude Tag] Fixed Claude in Slack sometimes ending a turn without posting its answer when a self-hosted runner's image has no python3
* \[Code Review] Fixed Code Review's monthly spend-limit comment and check-run card sending admins to Claude Code settings; they now link the Usage page, where that limit is set

**2.1.296**

October 9, 2026

**Added**

* Added a `code` key to the Claude apps gateway's `managed.policies[]`: the same settings as `cli`, also applied in Claude Desktop's Code tab; beside `desktop`, it turns on Claude Desktop's gateway mode
* Added `autoCompactWindow` to subagent frontmatter and `--agents` definitions, so a subagent can auto-compact earlier than the main conversation's window
* Added `CLAUDE_CODE_WORKFLOW_SUBAGENT_MODEL` to run every workflow agent on one model while other subagents keep theirs
* Added `CLAUDE_CODE_OVERLOADED_RETRY_MAX_DELAY_MS` environment variable to set a longer maximum delay for the backoff when retrying an overloaded (529) request
* Added a note in `/plugin` on a plugin whose hooks are left out because another enabled plugin has the same name
* Added an `allow_large` option to the Read tool so Claude can read a text file past the usual size limits in one call when it needs the whole file and the context has room
* \[Cloud sessions] Added a status filter to the Sessions and Runners lists on a self-hosted environment's Activity tab in admin settings; you can pick several statuses at once
* \[Claude Tag] Added creating, editing and deleting workspace and channel memory files on the Activity page's Memory tab for members with the Claude Tag Admin permission

**Changed**

* Updated `/cost`, the status line, `--max-budget-usd` and the SDK's cost figures to price Sonnet 5.5 cache reads at $0.10 per million tokens (was $0.20)
* Updated the bundled dataviz skill: lighter violet for the seventh series in light mode, softer primary text in dark mode, and compact y-axis labels like 1K
* Changed the default limit on MCP tool descriptions sent up front and on MCP server instructions from 2,048 to 4,096 characters
* Changed `←`: a turn or `!` command started while the session moves to the background is now stopped instead of finishing out of sight
* \[VSCode] Changed Claude in Chrome to ask before browser actions in every session, including one connected with `@browser`, as the terminal does; allowing a site for the session stops repeat asks
* \[Claude Tag] Changed Claude in Slack to show the footer with the session link, model and cost only on its newest reply in a thread; the reply before it drops the footer

**9 improvements**

* Improved fullscreen mode: the link under the mouse pointer is now underlined to show it can be opened
* Improved transcript toggle (ctrl+o) responsiveness in code-heavy conversations by caching syntax-highlighted code blocks
* Improved Claude Desktop's Code tab behind a Claude apps gateway: when a session can't start, including on a machine not set up for the gateway's `code` settings, the reason shows as a reply
* Improved the errors for a refused cloud session: they now say why your organization's policy couldn't be loaded, and name an API key or auth token that overrides your claude.ai login
* Improved `--debug` output to name unrecognized frontmatter fields in custom agent files, with a hint for likely typos
* Improved auto mode: a tool call that wasn't run because auto mode's check had no usable answer now shows as a dim "Not run" row instead of a red error
* Improved `--debug` output for hooks: command hooks on tool calls, prompts, SessionStart and Stop now log their command, plugin, outcome and duration when they finish, so a slow hook is identifiable
* Improved `CLAUDE_CODE_TRANSCRIPT_LOCAL_GC`: a large transcript file is no longer rewritten when that would free under 10% of it
* \[Code Review] Improved Code Review admin settings to say why a setting couldn't be saved, such as a policy restriction, instead of a generic failure message

**56 bug fixes**

* Fixed managed-settings `PreToolUse` hooks that deny a tool call with `"continue": false`, and managed `prompt` hooks that block one, refusing the call but not ending the turn
* Fixed PostToolUse hooks in managed settings not applying `updatedMCPToolOutput` in some sessions
* Fixed headless sessions starting a folder's `.mcp.json` or plugin MCP server that was switched off for that folder, after changing directory or reloading plugins
* Fixed a Claude apps gateway that serves `allowedProviders` with `"gateway"` locking out laptops that name that gateway in user settings
* Fixed a saved Claude apps gateway sign-in being ignored on machines whose managed settings set `forceLoginMethod` to `gateway` with no `forceLoginGatewayUrl` (regression in 2.1.295)
* Fixed `--teleport` opening an empty conversation when the session's history could not be read
* Fixed token counts for Haiku 5.5 and other models that take only adaptive thinking, which failed behind some gateways and were counted with budget thinking elsewhere
* Fixed resumed subagents being told that the user rejected a tool call that a session shutdown had interrupted
* Fixed hook output being altered when it contained text resembling a plugin hint tag
* Fixed secret redaction in shared transcripts and debug logs missing some values that follow a key with no value, including in JSON written inside a shell string
* Fixed a stray `52;c;…` escape sequence printed on screen after copying in older VTE-based terminals such as MATE Terminal
* Fixed toasts and notifications waiting unseen for as long as the `/diff` panel or dialog was open
* Fixed Esc or an interrupt during a `UserPromptSubmit` hook or a mod's `prompt.submit` hook ending headless sessions, clearing the typed prompt, or letting the unchecked prompt through
* Fixed SessionStart hooks of a plugin loaded after a headless session starts being skipped when a different plugin with the same name, or another spelling of it, had already run
* Fixed `claude self-hosted-runner` printing misleading errors when registration is refused: it now names the org admin setting, or says a restarted on-demand runner needs a fresh work order
* Fixed a self-hosted runner session's git fetch, pull and push failing while another session of the same repository starts on a runner with `--capacity` above 1
* Fixed workflow scripts silently truncating results, agent options and other values nested deeper than about 20,000 levels, and deeply nested results writing huge task output files
* Fixed a plugin's served `$` methods running in the main session's working directory instead of the calling agent's, and ignoring the turn their calling hook holds
* Fixed `$.agent.register` succeeding from a mod's hook that was still running after the mod was reloaded or removed; the call is now refused
* Fixed `$.http.fetch` in mods refusing a `HEAD` request when the response declares a `Content-Length` over the 4 MiB body limit
* Fixed `claude plugin marketplace add`, `marketplace update` and `plugin install` failing with an internal error for a marketplace named like `constructor`; `add` now refuses such names clearly
* Fixed a plugin secret named `constructor` or `prototype` being deleted by the next save of that plugin's options
* Fixed cloud sessions skipping auto mode's checks on Claude in Chrome actions that a saved permission allows when their feature flags had not loaded
* Fixed `CLAUDE_CODE_RESUME_INTERRUPTED_TURN` re-running a finished turn after a restart when an MCP tool result had ended that turn
* Fixed Bash permission checks auto-approving some commands that assign the `BASH_ARGV0` shell variable and then use it; these now prompt for approval
* Fixed Edit and NotebookEdit replacing every non-ASCII character in files that are not valid UTF-8 (Windows-1252, Shift-JIS, GBK); such edits are now refused
* Fixed a prompt sent just after `←` being run twice, once unseen in the foreground, when the background service was slow to answer
* Fixed a prompt sent while SessionStart hooks were still running vanishing when `←` moved the session to the background; it is still not sent, but `↑` now brings it back
* Fixed a late-loading plugin's SessionStart hook output reaching the new conversation after `/clear` in headless sessions
* Fixed PowerShell commands not seeing variables that hooks write to CLAUDE_ENV_FILE (when the file holds only plain assignments)
* Fixed Claude calling cloud sessions non-interactive and suggesting `/mcp` or `claude mcp` when an MCP server needs authentication
* Fixed `/code-review` ending on a raw JSON array in cloud sessions, the Agent SDK and IDE integrations; the findings now print as a numbered list
* Fixed auto mode occasionally refusing one update to your own artifact, saying its sharing had changed when it had not
* Fixed skills synced from claude.ai never finishing their install, and being downloaded again at every sync, when several sessions share a config directory
* Fixed a plugin synced from claude.ai being disabled when the marketplace dependency it declares was also synced from claude.ai
* Fixed a startup hang on macOS when plugin paths copied from a Linux machine pointed under /home
* Fixed the Workflow tool refusing script files with CRLF line endings, such as files checked out on Windows
* Fixed OpenTelemetry `tool_result` events missing `git_commit_id` after `git commit -q` or `git -C <dir> commit`
* Fixed `CLAUDE_CODE_TRANSCRIPT_LOCAL_GC` dropping a message from the saved transcript when its text held a Unicode line or paragraph separator (U+2028, U+2029)
* Fixed `claude purge` leaving a prompt in the history file when its text held a Unicode line or paragraph separator (U+2028, U+2029)
* Windows: Fixed PowerShell commands longer than about 1 KB always asking for permission, so allow rules and read-only detection now apply up to 32 KB
* Windows: Fixed stdio MCP servers being force-killed at shutdown; stdin now closes first and the process tree is killed only if the server is still running after 300 ms
* Windows: Fixed `claude plugin install` failing for GitHub `owner/repo` plugin sources on machines with no GitHub SSH key; the clone is now retried over HTTPS
* Windows: Fixed `rm -rf /c/Users/<name>` in Git Bash not asking in bypass permissions mode
* \[VSCode] Fixed `claudeCode.spinnerVerbs` missing from the extension's settings, so settings.json now completes and validates it; a malformed value no longer breaks the chat panel
* \[VSCode] Fixed chat links written as a full Windows path, such as C:\repo\file.ts or file:///C:/repo/file.ts, not opening the file on Windows
* \[VSCode] Fixed the working indicator still animating when reduced motion is turned on in your OS, in VS Code, or with the `prefersReducedMotion` setting
* \[VSCode] Fixed the prompt cache clock reading warm after the panel caught up on messages late, such as after the display was off or a remote window reconnected
* \[Cloud sessions] Fixed every cloud session waiting for a self-hosted runner showing the same queue position; each now shows how many sessions are ahead of it
* \[Cloud sessions] Fixed a message you send while Claude is still replying in a cloud session jumping above that reply when it finishes; it now stays below it, including after a reload
* \[Claude Tag] Fixed links to URLs that contain parentheses breaking in some of Claude's Slack replies and task checklists, which showed stray bracket text and opened the wrong page
* \[Claude Tag] Fixed Claude's Slack replies drawing color swatches beside codes that only look like hex colors, such as six-digit pull request numbers
* \[Claude Tag] Fixed the plugin confirmation card Claude posts in a Slack channel showing a plugin's ID instead of its name
* \[Claude Tag] Fixed Claude in Slack posting a card to remove a plugin the channel's own settings don't include; it now explains where the plugin comes from instead
* \[Claude Tag] Fixed Claude in Slack sometimes losing its reply when a session in a self-hosted environment moved to a new runner partway through a task
* \[Code Review] Fixed the Code Review check sometimes staying "in progress" on a pull request after the review finished; it now shows the review's result

**2.1.295**

October 8, 2026

**Added**

* Added `onFailure: "block"` for command and HTTP hooks: a hook that can't start, times out, or exits with an unexpected code blocks the action instead of letting it through
* Added Program Status Protocol (OSC 7501) support: terminals that implement it can show whether Claude Code is working, waiting on you, or done
* Added quoted text to the `/copy` picker, so a drafted message copies without its `>` markers
* Added a warning to `claude plugin install`, `enable`, `disable` and `marketplace add` when the settings file they write to does not load
* Added a line on stderr, when it is a terminal, that says what a `claude -p` run is waiting for when it stays open after its last turn
* Added support for `timeouts.upstream_ttfb_ms` on the Claude apps gateway's Bedrock, Vertex, Foundry and other cloud upstreams: a value you set now limits how long a stream may take to start there, after which it fails over or gets a 502
* Added a "Backgrounding cancelled" message when you stop the turn while `←` is waiting for the current tool to finish
* Added an optional `models` list to every Claude apps gateway upstream: only the listed models are sent there, on failover too, and one `*` in an entry is a wildcard
* Added support for `forceLoginMethod: "gateway"` and `forceLoginGatewayUrl` in your own user settings on machines with no managed settings, so `/login` opens on that Claude apps gateway
* Added advice to `claude plugin validate` when a plugin's README has no install line: it prints the line to paste and never changes the exit code, even with `--strict`
* Added `upstream_request_id` to the Claude apps gateway's `inference` audit event: the request ID from Amazon Bedrock, the Anthropic API or another upstream, for support cases
* Added `$.ui.notify` for mods: raises a native notification through your own notification setting and says which channel sent it
* Added children to a mod's `Button`: strings and `Text`, so a row of a list is one pressable with a chip or a dim detail inside
* Added `CLAUDE_CODE_RETRY_WATCHDOG_MAX_WAIT_MS` to limit how long unattended retry mode (`CLAUDE_CODE_RETRY_WATCHDOG`) waits out 429 and 529 errors
* Added a `request-id` header to the Claude apps gateway's successful inference responses, so `request_id` in Claude Code telemetry matches the gateway's audit log
* \[VSCode] Added a chat row for files Claude sends you: click a file's name to open it in the editor; Claude's caption shows underneath, and the row stays visible in Focus view
* \[Claude Tag] Added a confirmation in Claude Tag admin settings before adding a channel manager moves that member to Custom roles, which can remove their other access

**Changed**

* Changed MCP tool descriptions the model loads through tool search to be cut at 16,384 characters instead of 2,048
* Changed subagents to preload at most 32 skills from the `skills` field, each once; a subagent with the Skill tool can still invoke the rest
* Changed Ctrl+C at the idle prompt of an attached background session to leave a pending `/loop` wakeup alone, so pressing it twice detaches and the loop keeps running; press Esc to stop it
* Changed `claude agents` stopped with its background service (macOS, or Linux without the service installed): running sessions now stop in about a minute unless it is run again, and a notice says so
* Changed claude.ai connectors to negotiate MCP protocol version 2026-07-28 by default on installs that fetch no flags; `MCP_PROTOCOL_NEGOTIATION=legacy` opts out
* Changed Artifact pages with no background of their own to show on white instead of off-white
* Changed what Claude and you read when a mod denies a tool call after the tool ran: it now says the tool ran and a plugin withheld its result
* Changed tab stops to count from where a text starts instead of from the screen's left edge: an answer indented by 2 has its first stop 8 cells in, where it was 6
* Changed the Artifact tool's permission prompts with telemetry disabled to the same five questions other installs get, instead of asking before each read of someone else's artifact and each data edit
* Changed scheduled and Run now routine runs in installs with telemetry disabled to publish new private artifacts, and update your own, without asking, as in other installs
* Changed toasts from your organization's mods to show ahead of other mods' toasts instead of waiting behind them
* Changed the Claude apps gateway to start with a warning and serve a `desktop` policy key its bundled Claude Desktop schema doesn't know, so new Desktop settings need no gateway upgrade
* Changed WebSocket (`ws`) MCP servers: a message over 16 MiB is no longer parsed and closes the connection, the limit the other transports already have
* Self-hosted runner: Changed the runner to stop passing `CCR_AUTO_MODE_ALLOW`, `CCR_AUTO_MODE_ENVIRONMENT` and `CCR_AUTO_MODE_SOFT_DENY` into a session's environment
* \[Claude Tag] Changed the settings confirmation cards Claude posts in a Slack channel to stay open for 30 minutes instead of 10
* \[Claude Tag] Changed Claude's notice that a channel shared across Enterprise Grid workspaces uses organization defaults to post only when someone mentions Claude, at most once a month

**13 improvements**

* Improved token counts behind a Claude apps gateway on Amazon Bedrock, which `/context` and large file reads use: the gateway now gets them from AWS's CountTokens API instead of a one-token model request. Grant `bedrock:CountTokens` to use it
* Improved the Claude apps gateway to log a warning every 30 seconds while its PostgreSQL database is read-only, saying what fails and how to recover
* Improved the status shown in Remote Control, claude.ai and the desktop app for a session waiting on a permission prompt to name an MCP tool by its server and readable name instead of its `mcp__server__tool` identifier
* Improved background requests behind a Claude apps gateway to use Haiku 4.5 instead of the session's model, falling back to the session's model where the gateway does not serve Haiku 4.5
* Improved how the Claude apps gateway handles models not listed under `models:` in Amazon Bedrock regions outside AWS's US geography. AWS always refused those requests; the gateway now tries the model in your own region, and a refusal names the model to add
* Improved headless `rate_limit_event` usage-limit warnings to say whether the account has extra usage turned on
* Improved the built-in `plugin-authoring` skill: it no longer tells a session with no terminal to run terminal commands, and explains sharing a mod only when asked
* Improved Grep input handling: a search sent with grep's `-l`, `-c` or `-r` flag now runs instead of failing the call
* Improved `claude plugin validate` and plugin loading: when a hooks module is refused over a rebound top-level `var`, the error now names the line that rebinds it, the cause, and a fix
* Improved the Workflow tool's `scriptPath` refusal: it now says to pass the script inline via `script`, the route that works in sessions without a Read tool
* Improved what Claude is told when a large file it sends fails to upload with no reason given, so it reports the failure instead of shrinking the file
* \[Cloud sessions] Improved how quickly a cloud session catches up after its connection drops: activity you missed now appears all at once instead of row by row
* \[Cloud sessions] Improved the setup script box in the cloud environment form: it starts taller, grows with your script, and can be resized by dragging

**97 bug fixes**

* Fixed every request failing on a `[1m]` model when a gateway, Bedrock, Vertex or Foundry refuses the context-1m beta; Claude Code now resends without it
* Fixed `claude -p` text output dropping earlier responses when background work started another turn; each turn's response now prints when the turn ends
* Fixed remote MCP servers in headless and SDK sessions staying disconnected after an outage longer than 15 seconds, or reconnecting in a tight loop to a server that drops each connection right after it connects; repeated drops now back off, up to 30s
* Fixed remote MCP connections being dropped when a server's error reply happened to contain a network error name
* Fixed MCP servers that repeat a pagination cursor being asked for the same page up to 20 times at every connect
* Fixed CSS, JavaScript and XML files returned by MCP tools being saved as .bin, which the Read tool refuses; font and icon files now get their own extension too
* Fixed Bash tool calls failing when the model passes `command_description` instead of `description`
* Fixed Claude in Chrome not applying a site deny rule written with port 80 (`host:80`) to plain `http://` pages on that host
* Fixed `/plugin`'s Errors tab removing a marketplace that failed to load, and uninstalling its plugins, on Enter without asking first
* Fixed `claude plugin marketplace add` reporting success for a marketplace whose name no plugin can be installed under; such an add is now refused
* Fixed `CLAUDE_AUTO_BACKGROUND_TASKS` moving a subagent to the background while an edit or shell command waited behind it, which started that call before the subagent finished
* Fixed PushNotification saying a push was not sent in `claude remote-control` sessions right after a phone message, without the `/config` toggle, or when started from inside Claude Code
* Fixed files sent from remote sessions being refused as "could not be vouched for" when more than 256 were sent at once
* Fixed a rare failure to load managed settings at startup right after a login refresh
* Fixed `/tui` exiting without a message, or with a raw system error, when Claude Code could not be started again
* Fixed a link address shown as text being hidden by a colour or conceal style a reply left on, including where it wraps in a table or a question preview
* Fixed Fable models listed in `availableModels` not appearing in the `/model` picker for sessions signed in to a Claude apps gateway; such a model now shows its built-in row in place of a `modelPicker` row added for the same model
* Fixed the Claude apps gateway's admin spend view showing a developer's old groups and group cap after their session stopped carrying groups
* Fixed `CLAUDE_CODE_DISABLE_NONESSENTIAL_TRAFFIC` hiding the Claude apps gateway spend limit in `/usage` and the status line. The spend limit request goes to the gateway the session is signed in to
* Fixed subagents in their own linked worktree being shown the parent session's git branch, status and recent commits
* Fixed Claude stopping at the end of the current tool when text typed in the prompt cancelled backgrounding with `←`; Claude now keeps working in the foreground
* Fixed `--tools` and `--restricted` not applying to built-in tools that register after launch, and deprecated tool names reaching tools outside the caller's tool set
* Fixed an interrupt not ending the turn until a timeout while Claude waited for an MCP server's resource list
* Fixed a mod's hook being handed a deeply nested tool input cut short with no error, so a guard could pass content it never saw
* Fixed Esc not stopping a self-paced `/loop` that was moved to the background with `←`; cancelling a pending wakeup now shows a notice
* Fixed commands and hooks in background sessions inheriting `FORCE_COLOR=3`, which put color escape codes into the output Claude reads
* Fixed `claude agents` starting a new background service as it exited when both were stopped with a session open (for example at a reboot), which could delay shutdown and restart an interrupted session
* Fixed a custom agent named `worker` being shown as "Agent" in auto-mode denial notices and in the activity lists of task detail views
* Fixed Bash permission checks for for-loops over glob patterns, improving permission-check accuracy
* Fixed forked skills invoked from Workflow subagents delivering their results to the main conversation instead of the invoking agent
* Fixed in-process agent teammates failing their first SendMessage call until they loaded the tool through tool search
* Fixed Claude being told on resume that an unfinished background workflow may have been stopped by `TaskStop`, which can never be the cause
* Fixed Claude not being told when you stop a long-running MCP tool call from the tasks panel or a connected client
* Fixed a background session's `/loop` stopping without notice when its next wakeup came due while the session's process was down; the session now says so and Claude is told
* Fixed raw terminal hyperlink bytes in a reply or a teammate's message being drawn as a clickable link with a hidden address
* Fixed plugin marketplaces whose repository has large git submodules failing to add or refresh: only the submodules that hold plugin files are now fetched
* Fixed the `/advisor` dialog showing a checkmark on a saved advisor model that is no longer available; it now opens on "No advisor"
* Fixed the notification for an MCP tool call that moved to the background showing a shortened task id
* Fixed vim mode's `~` moving the cursor past the last character of a line, so `x` after it did nothing, and `3~` running on into the next line
* Fixed the cursor landing one character too far after pasting accented text copied from macOS (such as a file name) into the middle of the prompt
* Fixed the terminal freezing, with ctrl+c ignored, when a response ran to tens of thousands of lines
* Fixed calls a mod makes while it reloads during a plugin hooks worker restart getting past another mod's guard hook that has a `.catch`; such calls are now refused
* Fixed plugins whose hooks module nests code thousands of levels deep failing to load or validate with a bare stack-overflow message
* Fixed `claude plugin test` passing a `session.append` hook that removes tool call, tool result or thinking blocks that a real session keeps
* Fixed Claude not being told it can resume background subagents with SendMessage after a session was killed and resumed a second time
* Fixed a file being treated as already read after a Bash command such as `cat` ran without printing it
* Fixed plugin options named `constructor` or `prototype` always reading as their default and never reloading the plugin when edited
* Fixed a mod's hot reload missing a save made while `/reload-plugins` or session start was reading the mod's files
* Fixed the mod hot-reloading question being asked again every turn for the whole session when it is approved without picking an answer
* Fixed `/model`, `/fast` and `/output-style` saving their setting without asking a plugin's `config.set` hook
* Fixed bold text being drawn faint in piped output when it directly follows dim text
* Fixed replies whose quotes nest deeper every few lines freezing the terminal for seconds and using gigabytes of memory
* Fixed a mod's hot reload missing a save made within a few milliseconds of its last reload, which left the mod on its old version until the next save
* Fixed `claude mcp serve` background Bash results not naming the output file, and its tool description promising a notification that never arrives
* Fixed an async SessionStart hook's unchanged context being added to the conversation again on every resume
* Fixed variables a SessionStart hook writes to `CLAUDE_ENV_FILE` not reaching the Bash tool after an in-app `/resume` or `/branch`
* Fixed a skill's `allowed-tools` and `effort` being dropped when the Skill tool finished before the response stream ended, which denied the skill's Bash commands in `-p` runs
* Fixed a tampered cache of server-managed settings making a person's own plugin count as organization-managed on machines whose managed settings list or enable plugins
* Fixed Claude 3 Opus and Claude 3.x Sonnet sessions being offered tool search, which those models reject, where feature flags are unavailable
* Fixed generated type files being written into a `--plugin-dir` plugin's folder in `-p` and SDK sessions; they are now written only where a mod is being developed
* Fixed text with tabs or bidirectional control characters losing its end at the edge of the screen or drawing over nearby rows
* Fixed `/model` saying a Max effort pick was saved as your default for new sessions; Max applies to the current session only
* Fixed an async hook's JSON output being ignored when it is printed over several lines
* Fixed the Read tool rejecting calls with an empty `pages` parameter instead of treating it as omitted
* Fixed project-scope plugins not loading in VS Code on Windows due to drive-letter casing (anthropics/claude-code#74612)
* Fixed `plugin install` and `uninstall` at project or local scope on Windows missing the install record, or adding a second one, when only the drive letter's case differs
* Fixed a queued message being lost when pulled back into the prompt with `↑` or `Esc` just after `←`: prompt history now keeps it
* Fixed mod hot-reloading turning off for the whole session when an SDK host closed its enable question before anyone answered; the question is now asked up to three times
* Fixed a prompt that a mod's `prompt.submit` hook rewrote or dropped still being saved as typed to prompt history and to the transcript's queued-prompt records
* Fixed non-interactive sessions telling you about MCP servers that need authentication when your request doesn't use them
* Fixed the `claude_code.auth` OpenTelemetry login event not being emitted on Claude apps gateway sign-in. The event is exported when OpenTelemetry is configured on the machine or the session is already signed in to the gateway
* Fixed a plugin that adds very large interfaces getting another plugin unloaded when the plugin hooks worker stalls
* Fixed Edit treating a file as fully read when its contents changed without its modification time advancing
* Fixed short command output with Windows line endings (CRLF) being drawn on a single line
* Fixed a stopped scheduled task coming back on resume after a rewind, and a scheduled task being lost on resume after Esc or a rewind following a compaction
* Fixed the terminal freezing for seconds or minutes while syntax highlighting code with very long lines, long runs of blank lines, or unclosed strings and heredocs
* Fixed temporary files left under `~/.claude/seed-admin` by an interrupted `/ultrareview` upload never being removed by the retention cleanup
* Fixed Desktop and SDK sessions refusing to switch back to auto mode until restart after `disableAutoMode` was removed from settings
* Fixed claude.ai-synced plugin hooks failing with "Plugin directory does not exist" in long-running sessions after another session synced a plugin update
* Fixed the prompt sent after a `/rewind` being lost, and the removed turns coming back, when the session was moved to the background or resumed after being killed
* Fixed cloud sessions hanging when a mod's `session.receive` hook asked for permission before passing a message on
* Fixed macOS background sessions that restart together after an update sometimes running outside the stable app wrapper, so folder-access prompts could reappear
* Fixed an MCP sign-in or reconnect that finishes late in headless and SDK sessions relisting a server set with `setMcpServers()` as your own
* Fixed changing the auto-update channel in `/config` saving before a plugin's `config.set` hook was asked
* macOS: Fixed a file count at session start that could reach other apps' data and raise the "access data from other apps" prompt when a session starts in the home folder or above it
* \[VSCode] Fixed "Fork conversation from here" and Rewind's conversation restore failing with "Message not found in session" after a background agent's activity or one of the panel's own status lines
* \[VSCode] Fixed Ctrl+Shift+Tab, Cmd+Shift+Tab and Alt+Shift+Tab in the chat input also switching the permission mode, and Ctrl+Tab accepting the suggested prompt
* \[VSCode] Fixed keyboard focus bouncing between two Claude views visible at once, which could send typed text to the wrong conversation
* Self-hosted runner: Fixed git fetches being cut off while the git server was still reporting progress on a large repository; `CLAUDE_RUNNER_FETCH_SERVER_PROGRESS_CAP_MS` tunes or turns off the wait
* \[Cloud sessions] Fixed a message sent right after unarchiving a cloud session sometimes getting no reply because no container could start for it
* \[Cloud sessions] Fixed some older routines starting their runs without ever giving Claude their saved prompt; those routines now run their prompt again
* \[Claude Tag] Fixed channel links and @-mentions in a forked thread's "Continued from" card showing as raw Slack codes
* \[Claude Tag] Fixed Slack's Working status spinning on under a thread after `@Claude !restart` had already confirmed the restart
* \[Claude Tag] Fixed another app's or bot's @Claude going unanswered in a busy channel where Claude had stopped reading untagged messages
* \[Code Review] Fixed Code Review re-reviews saying no issues were found while earlier findings were still open; the comment now says how many remain open
* \[Code Review] Fixed Code Review still skipping a large CLAUDE.md's rules when the pull request edits that file
* Fixed web searches and `agent` hook evaluations taking much longer at `xhigh` and `max` effort

**2.1.294**

October 8, 2026

* Fixed `prompt` and `agent` hooks written as instructions (such as "Block commands that...") allowing what they should block
* Improved how `prompt` hooks on Stop and SubagentStop written as instructions (such as "Carry on if the build is broken") are judged, so Claude is less likely to stop early

**2.1.293**

October 7, 2026

**Added**

* Added Claude Haiku 5.5 (`claude-haiku-5-5`), now the default Haiku model on the Anthropic API — 1M context, $0.10/$0.50 per Mtok ($0.50/$2.50 for prompts over 100K)
* Added `agentType` to the `subagentStatusLine` payload, so scripts can tell custom subagent types apart
* Added `isDeferred` to `$.tool.register` for mods: `false` lists the tool's schema in the prompt from the start instead of behind tool search

**Changed**

* Reverted the auto mode denial message change from 2.1.281 that told Claude a denial covers the outcome, not only the exact command
* Reverted the 2.1.290 fix for cloud sessions staying asleep after a container restart lost a pending `/loop` wakeup or scheduled task; Claude is no longer told, and the session stays asleep
* Changed claude.ai skill syncing to check for changes about every 40 minutes, instead of every 10, while no session is in use
* Changed the order of agent lists and of MCP servers announced to the model: names with non-ASCII characters now sort after ASCII names
* Changed OpenTelemetry `claude_code.at_mention` logging to emit at most 100 agent and 100 MCP-resource events each time a prompt is read
* Self-hosted runner: Changed the orchestrator to sleep 4 to 6 seconds between polls instead of a constant 5, so several replicas for one environment stop polling at the same moment
* \[Claude Tag] Changed Claude in Slack to join announcement channels, where only admins can post, without posting its intro
* \[Claude Tag] Changed the limit on channel rules in Claude Tag admin settings from 20 to 50 for each workspace and for the organization-wide Slack page

**7 improvements**

* Improved startup for Team and Enterprise organizations: policy and managed settings are fetched earlier, and a stalled request is retried after 3 seconds
* Improved Claude in Chrome: fewer page actions are refused when the browser is slow to report its tabs
* Improved the Claude in Chrome message in cloud sessions when the browser can't be reached: if you belong to more than one organization, it now says the extension must be signed in to the same one, and how to change that
* Improved the Bash edit diff note to say the listed files changed while the command ran, which can include writes by other processes
* Improved artifacts: Claude pins libraries to exact versions two weeks old or older
* \[Claude Tag] Improved Claude Tag admin settings to list an Enterprise Grid that isn't connected yet, with a Connect button
* \[Code Review] Improved Code Review's Add a repository dialog to list each repository that couldn't be added and why, such as missing GitHub write access

**38 bug fixes**

* Fixed Claude sometimes treating its own last actions before a context compaction as done after it, and retracting or redoing finished work
* Fixed a memory leak where an HTTP MCP connection kept every request it had sent until it closed
* Fixed a message sent while Claude was working being lost when `←` moved the session to the background; if a queued message can't move, `←` now stays put and says so
* Fixed `/model` effort ←/→ wrapping past the highest or lowest level, which could accidentally save Low as a model's default effort
* Fixed `/tui` disconnecting Claude in Chrome in a session started with `--chrome`, and ignoring `--no-chrome`
* Fixed Claude being told to continue or message subagents with `SendMessage` in sessions, including resumed ones, where a host, a permission rule or a `--tools` list removed that tool
* Fixed subagents and `--agent` sessions being told a built-in tool was disabled for the whole session when only their own tool list left it out
* Fixed a claude.ai-synced skill's edited description sometimes not reaching the model until a new conversation or `/clear`
* Fixed `claude logs`, `stop`, `kill`, `rm` and `claude daemon status`, `stop`, `uninstall` sometimes signing you out when your login had expired or was about to
* Fixed the footer's agents count disappearing after a momentary failure to read the sessions folder (for example, too many open files)
* Fixed a custom agent named `worker` being shown as "Agent" when it starts, and the agent detail dialog's title losing the agent type once the agent finishes
* Fixed the Artifact tool's transcript row briefly reading `Artifact("(unprintable path)")` while a publish call was still streaming in
* Fixed the `/ultrareview` upload on Linux wrongly refusing some repositories, such as one inside another checkout, over a settings file that "could not be parsed" while a sandboxed command was running
* Fixed the `/ultrareview` upload's refusal over split-index files advising a git command that could leave git unable to read its index
* Fixed replies in very long Remote Control and cloud sessions that could still appear a block at a time instead of streaming in
* Fixed Remote Control uploading a session's starting history again after every credential recovery
* Fixed PushNotification reporting "Remote Control inactive" in sessions started with `claude remote-control`
* Fixed a mod's hooks on `classic.*` events being skipped while the plugin hooks worker restarts, which left settings hooks to answer without them
* Fixed `claude plugin test` failing for mods that call `$.session.append`; tests can read the appended rows back with the new `mock.session`
* Fixed `claude plugin eval` refusing every Bash-granting run on Macs with Docker Desktop (links under `~/.docker/bin`); the refusal now names which part of a credential store held the link
* Fixed the Claude apps gateway refusing to start when a `desktop` policy sets Claude Desktop's built-in browser keys, such as `builtinBrowserEnabled`
* Fixed `claude agents` offering bypass permissions that background sessions then ignored when consent was saved only in `.claude/settings.local.json` or a `--settings` file; it now asks for consent first, and a session that ignores bypass shows a short notice that stays
* Fixed `←` backgrounding a session after 10 seconds while the prompt held unsent text (it now cancels the move) or a question was waiting for your answer
* Fixed Esc, or No without feedback, on a permission prompt not stopping the turn when `←` had just been pressed to move the session to the background
* Fixed the agents view briefly replacing the session list with placeholder rows when the sessions folder could not be read (for example, too many open files)
* Fixed path-scoped rules and nested CLAUDE.md files not loading when Claude views a file with a single-file cat, head, tail, sed -n or grep command in the Bash tool instead of the Read tool
* Fixed pasted text that begins and ends with the same words sometimes being sent to Claude as if it had been typed
* Fixed a skill name in pasted text being treated as typed when an accent typed or pasted right after the paste merged into its last letter
* Fixed `/feedback` returning to the drafts list after Ctrl+O or Ctrl+Z while a report was sending, leaving the send impossible to cancel
* Fixed `claude purge` stopping silently (exit 0, or a hang in a terminal) when a file or folder could not be deleted; it now deletes the rest, lists what it could not delete, and exits 1
* Fixed keybindings.json checks: a lone " " (space key) is no longer reported as an error, and keys like "ctrl+ k" now get a warning
* Fixed vim mode `>>` and `<<` on a line of only spaces leaving the cursor past the end of the line, where a following `x` deleted nothing
* Fixed vim mode: after deleting whole lines in Visual mode (`V` then `d`) the cursor lands on the first non-blank, and `.` after it acts on the cursor's line
* Windows: Fixed stopping a status line, hook, or shell command sometimes terminating an unrelated process that had been given the same process ID
* \[Claude Tag] Fixed Claude in Slack saying a workspace isn't set up in Enterprise Grid channels shared across workspaces when Slack labels a message with a workspace that isn't connected
* \[Claude Tag] Fixed Claude in Slack stopping mid-task in a channel when an admin changed the channel's connectors, plugins, skills or rules; the change now applies once Claude finishes
* \[Claude Tag] Fixed asking Claude in Slack to run a thread's routine now with extra notes starting a separate run that couldn't post back; the run now continues in that thread
* \[Claude Tag] Fixed an access bundle's Add a connector dialog in Claude Tag admin settings showing every Google connector as connected after one Google sign-in

**2.1.292**

October 6, 2026

**Added**

* Added `--marketplace <source>` to `claude plugin install`: adds the marketplace if needed, under the same policy checks as `claude plugin marketplace add`, then installs the plugin from it
* Added an `effort` parameter to the Agent tool, so Claude runs a sub-agent at the effort level you ask for
* Added `CLAUDE_CODE_OVERLOADED_RETRY_BASE_DELAY_MS` environment variable to set a longer base delay for the backoff when retrying an overloaded (529) request
* Added `prompt.autocomplete`, an event a mod hooks to add its own rows to the prompt box's autocomplete list
* Added prompt caching to `$.model.complete` for mods: `prompt` and `system` take blocks of text, and `cache: true` on a block caches the request up to it
* Added workflow agents to the `agent.spawn` mod hook, with their run and index, so a mod can refuse them
* \[Claude Tag] Added an Edit button to the Allowed domains card on a channel's Configure page, so Enterprise admins can open the access bundle that sets the channel's domains
* \[Code Review] Added the period's total with its change from the previous period, and a breakdown by repository, to the PRs reviewed chart in Code Review analytics

**Changed**

* Changed local (stdio) MCP server connections to negotiate protocol version 2026-07-28 by default on every install, including Bedrock, Vertex and Foundry; `MCP_PROTOCOL_NEGOTIATION=legacy` opts out
* Changed `claude plugin test`: a failed `expect` inside a hook the test registered, or a stub answer the engine refuses, now fails the test instead of passing silently
* Changed usage limit messages to write claude.ai settings links with https\:// so terminals and apps can make them clickable
* Changed scheduled and Run now routine runs to publish a new artifact only you can see without asking for approval; artifacts that request connectors or other access still ask
* Changed agent names to allow at most 256 characters: a longer one is rejected, and a skill's or a plugin file's `name` longer than that is ignored
* \[Claude Tag] Changed the first message of a Slack thread continued with `!fork` to a card showing where it came from, the request, and who asked, with a link to the original thread
* \[Claude Tag] Changed the organization-wide and default spend limit boxes on Claude Tag's spend limits page in admin settings to save only when you press Save or Enter, not when you click away

**13 improvements**

* Improved startup of `claude -p` and SDK sessions: the first turn no longer waits for HTTP and SSE MCP servers to answer `resources/list`
* Improved rendering speed of long bulleted or numbered replies: they stream, resize and re-open in the transcript (ctrl+o) much faster
* Improved Ctrl+C draft recovery: a cleared prompt now stays reachable with Up after a slash command or a sent message
* Improved hook output handling: `<system-reminder>` tags written in a hook's output are escaped before they reach Claude
* Improved tool input handling: Grep accepts `file_path` for `path`, and Write, WebFetch and Read ignore a few stray parameters instead of failing the call
* Improved the steps shown when a marketplace declared in a settings file has a name that looks like an official Anthropic marketplace
* Improved sandbox auto-allow: with strict sandbox mode set in user, managed or --settings settings, an interpreter command with an env var prefix like `FOO=bar python3 app.py` runs unprompted
* Improved the Artifact tool's listing: Claude now sees how many published artifacts you have and can list up to 200 at once instead of 50
* Improved cloud sessions after a restart: Claude is now told which stopped background agents it can resume by id
* Improved the Claude in Chrome message in claude.ai cloud sessions when the browser can't be reached: Claude is now told it may continue with alternatives if the user prefers
* Improved the /focus tip: it now invites you to try focus view mid-turn and shows how to switch back
* Improved startup with local (stdio) MCP servers that ignore the newer protocol check: after one slow connect they are remembered for 7 days and connected the older way without the wait
* \[Claude Tag] Improved `@Claude !status` in a channel to say when Claude has stopped reading its untagged messages, why, and that an @-mention starts it reading again

**64 bug fixes**

* Fixed subagent definitions with `permissionMode: auto` entering auto mode when auto mode is unavailable (disabled by settings, circuit breaker, or a model that doesn't support it)
* Fixed sandboxed commands being able to read the staged file copies of `/ultrareview` uploads under `~/.claude/seed-admin`
* Fixed a managed sandbox read-deny path (and user ones beside it) that appears or re-points mid-session not dropping project grants inside it or ending credential injection from files it covers
* Fixed a notebook or PDF read on macOS and Windows being able to return a file outside what was approved, through a link swapped in mid-read
* Fixed a tampered on-disk cache of server-managed settings being able to switch off or unseat the built-in policy plugin while the settings fetch failed
* Fixed `rm -rf` on the 8.3 short name or another alternate Windows spelling of the home folder or a drive not being treated as removing it
* Security: Fixed PreToolUse hook approvals and auto mode bypassing the permission prompt for file reads from network (UNC) paths
* Fixed a skill's or slash command's `allowed-tools` rule coming back in a later turn when you leave auto mode or plan mode partway through that turn
* Fixed `NO_PROXY` being ignored for Claude Code's own API requests (sign-in, policy, feedback, artifacts) when `HTTPS_PROXY` is set
* Fixed an MCP tool with a name longer than 128 characters making every request fail; that tool is now left out and an MCP error names it
* Fixed `claude plugin` commands such as `marketplace add` and `install` running before an organization's managed settings had loaded on a first run
* Fixed one-shot `claude -p` and Agent SDK runs stopping a background command 5 seconds after the final result, and one-shot `claude -p` runs dropping a scheduled wakeup; both are now waited for
* Fixed plan mode not being restored when resuming a session from the `claude --resume` session picker or with `/resume`
* Fixed saved scheduled tasks created after `/resume`, `/branch` or `/clear` never firing, and saved tasks ignoring later creates and deletes after two writes to the tasks file milliseconds apart
* Fixed a background session's `/loop` silently stopping when the session's process restarted (for example after a crash), because its pending wakeup was lost
* Fixed Grep and Glob reporting no matches when the file or folder they were given could not be read; Claude now retries once or tells you
* Fixed the Read tool returning only the first entry, with no error, when a PDF's `pages` was a list such as "6,9,15"; it now returns an error saying to read each page or range separately
* Fixed @-mentioned text files over 256KB being left out silently: Claude is now told the file's size and to read it in portions
* Fixed the usage limit alert repeating once per background agent when agents failed on a limit that had already stopped the main conversation
* Fixed Remote Control viewers seeing an empty subagent pane for background subagents in sessions hosted by the desktop app or an IDE
* Fixed cross-session delivery notices showing two sessions with similar names as one recipient, and the expiry notice blaming the desktop app when a terminal session let the message lapse
* Fixed Send now in the desktop app ending the subagent a turn was waiting on when another message was already queued
* Fixed `/bug`, `/share` and `/feedback <text>` starting over after Ctrl+O or Ctrl+Z while a report was being sent, and closing as cancelled after it had been sent
* Fixed `/remote-env` replacing your saved default environment when you pressed Enter right away: the list now opens on your default, and no row has a check mark when no default is in effect
* Fixed some pasted text reaching Claude as typed text when several pastes overlapped in one prompt
* Fixed vim mode leaving the cursor past the end of a line, j/k losing their column on shorter lines, and `f`/`t`/`F`/`T`/`;`/`,` jumping to, or deleting up to, a match on another line of the prompt
* Fixed `/add-dir` path box letting Shift+Enter or a paste add a line break, and treating fast-typed "tab", "up" or "down" as those keys
* Fixed fast typing, input-method text and decomposed accents being dropped while a prompt footer row was selected, and `!` leaving the row selected
* Fixed fullscreen mode sending a full-screen clear on every window resize and Ctrl+L when iTerm2 is detected, which may be what filled iTerm2's scrollback with stale pages
* Fixed a spurious "could not be examined" note for @-words that name no file when a Read deny rule is set and the working directory is under a symlink
* Fixed "instruction file not loaded" lines going stale or missing after `/cd` or a permission change, and added a transcript line when a nested one isn't loaded
* Fixed a compaction summary that repeated `/name` letting Claude invoke a skill that is reserved for the user
* Fixed Write, Edit, NotebookEdit and LSP rows, and single Read, Grep and Glob rows, hiding why a mod denied the call: the row now shows the reason
* Fixed a cloud session showing a turn that never ended when its worker was stopped just as the turn finished
* Fixed cloud sessions with a large transcript sometimes asking for a permission again after it was approved
* Fixed scheduled tasks and other queued notifications being lost in cloud sessions when a message was retried or edited while Claude was reading them
* Fixed cloud sessions forgetting the thinking setting chosen in the client when the session's container restarted
* Fixed Cowork cloud sessions saying a proxy blocked artifacts when Anthropic couldn't confirm the organization's settings
* Fixed plugins whose hooks module makes many `$.state` calls through one const taking minutes to load or validate
* Fixed `claude plugin validate` listing a matcher or state value for a hooks module that the engine reads from elsewhere
* Fixed `claude plugin validate` listing a `$.state` value read through a top-level `var` that was declared again or reassigned; such a module is now refused
* Fixed a plugin's served `$` method restarting the hook origin, which could run a guard hook with a `.catch` above it again without end
* Fixed plugin interface calls made while the plugin hooks worker restarts running without the hooks other plugins put on them
* Fixed a mod's `config.set`, `state.set`, `env.set` or `agent.spawn` hook that denies after calling `next(e)` being answered as a refusal: the hook is now reported as failed, by name
* Fixed `/theme`, the `/config` Theme menu and the first-run theme step saving a theme before a plugin's `config.set` hook was asked
* Fixed a plugin's `tool.check` hook answering allow running a tool that requires your answer (a question, a plan approval) without showing its dialog
* Fixed a mod's start-up prompt, command or subagent being queued a second time when the hooks worker was replaced
* Fixed a mod's hook that called `next(e)` and then failed while the turn was interrupted letting the call through; the call is now rejected
* Fixed a plugin's prompt drop or setting deny being ignored when its reason was longer than 4,096 characters
* Fixed an organization's plugin being unloaded on its own reload, or after another plugin crashed, when it returned a `$` name that a user-installed mod had added; the mod is now unloaded instead
* Fixed tool calls made while the plugin hooks worker restarts being answered without the plugins' permission hooks
* Fixed plugin `tool.call` hooks seeing some tool calls before misnamed parameters were repaired; a hook now sees the arguments the tool will run with
* Fixed a mod's guard hook with a `.catch` being skipped silently for calls another mod's hook makes beneath the guard's own `$` call; its `.catch` is now asked
* \[Cloud sessions] Fixed routine runs occasionally staying listed as running for hours after they had finished
* \[Cloud sessions] Fixed editing or duplicating a routine turning off its push notifications when the routine had no saved notification setting
* \[Cloud sessions] Fixed SVG, HEIC, TIFF and other less common image files failing to attach; they now attach as regular files
* \[Cloud sessions] Fixed approval prompts offering "Always allow" for connector tools that an organization set to require approval; the choice had no effect
* \[Remote Control] Fixed the first message of a new Remote Control session started from claude.ai/code accepting only images; it now accepts PDFs and other files like later messages
* \[Claude Tag] Fixed replies sent in a Slack thread while Claude was still on its first request there being held until that request finished, or missed when sent seconds apart
* \[Claude Tag] Fixed Slack threads woken only by GitHub pull request activity or a routine staying on their original model after an admin changed the channel or workspace default model
* \[Claude Tag] Fixed Claude sometimes posting a spend limit notice in Slack when the real cause was that your organization had run out of usage credits
* \[Claude Tag] Fixed a session hanging until interrupted when a permission prompt that can't be answered from Slack was denied automatically
* \[Code Review] Fixed a queued review failing when the pull request moved to a new base branch and the old one was deleted; the commit is now re-queued for review
* \[Code Review] Fixed reviews ignoring a CLAUDE.md's rules when the pull request edits that file; reviews now use its version from the base branch

**2.1.291**

October 6, 2026

* Fixed a regression in 2.1.290 where cloud sessions could drop answers to permission prompts
* Fixed a regression in 2.1.288 where the last messages of a session could be lost when quitting

**2.1.290**

October 5, 2026

**Added**

* Added `serverToolUses` to the result of a mod's `turn.step` hook: the tool calls the API ran itself (the advisor), each with its id, name, input, start and end
* Added `agentId` to the `tool.check` event of plugin hooks, so a hook can tell a subagent's permission check from the main session's
* Added `ceiling` to the question and verdict a mod's `tool.check` hook reads, naming the approval an organization requires for a tool
* Added `ThemeKey` and `Color` types to the plugin hooks typings, so an editor lists the theme colors a mod's drawing can name
* Added to `claude plugin validate`: each hook a mod registers at a gating site is listed with whether it has a `.catch` (`gatingHooks` under `--json`)
* Added a Deny button to the Claude apps gateway's sign-in approval page: it ends the pending sign-in, so the waiting terminal stops within seconds
* Added `claude attach <name>` and `claude logs <name>`: part of a session name works in place of the id
* Added `/claude-api managed-agents-onboard <url>` to set up the Managed Agents pattern a page describes as `ant apply` files
* Added `/claude-api managed-agents-onboard <quickstart-name>` to build a Console quickstart template, such as `deep-researcher`, with the `ant` CLI
* Added a warning when a managed settings file is a link to a file outside the managed settings folder
* Added a /status and doctor warning when managed settings ignore user-configured sandbox allowRead paths or allowed domains
* \[VSCode] Added a screen reader announcement, "Message queued.", when you send a message while Claude is working
* \[VSCode] Added a way to review and run a plugin marketplace's install or update command from the Manage plugins dialog
* \[Claude Tag] Added fast mode in Slack: mention Claude with `!fast` to switch a thread to fast mode, moving it to Opus if needed, and `!fast off` to switch back; replies show (fast) while it's on
* \[Claude Tag] Added the optional Path prefixes field when creating a custom connection in an access bundle, so its allow rule can cover only those paths instead of the whole host

**Changed**

* Changed `CLAUDE_CODE_DISABLE_NONESSENTIAL_TRAFFIC` to also skip the startup connection warm-up
* Changed Claude in Chrome so that a project's settings files can no longer turn it on; use `--chrome`, `/chrome` or your user settings
* Changed the Bash tool to ask for permission before running `pyright`, which is no longer treated as a read-only command
* Changed what a mod's `$.process.spawn` rejects with when another mod denies it after the child ran: it now says the call ran and a plugin withheld its result
* Changed the background daemon's log to write a multi-line message as one JSON-quoted line
* Changed skills and custom commands to refuse a `!` shell command that contains raw control characters other than tab and newline, with a message that shows where they are
* Changed `/artifacts`: opening an artifact in your browser now closes the list
* Changed Bash permission checks so that more forms of the `ps` command ask for approval instead of running without asking
* Changed plugin hooks so long text is clipped and logged instead of being refused or dropped silently
* Changed background sessions whose scheduled task is gone: they now move to Completed about 20 seconds later and can be updated or shut down when idle
* Changed the "Press ← again" confirm on a just-cleared prompt: a second ← no longer has to wait a second before it switches, and holding ← down now switches too
* Changed the errors shown when the `/ultrareview` upload fails at a git step: they name the step and what to try, and no longer repeat git's own error text
* Changed `/code-review` at medium effort to also report cleanup and CLAUDE.md conventions findings on models without tuned review settings, including Opus 5.5 and Sonnet 5.5
* Changed an in-process teammate's `agent_id` in Agent results to its agent ID (its `name@team` address stays in `teammate_id`); TeammateIdle hooks no longer fire from its subagents or forks
* Changed background sessions waiting on a scheduled wakeup (`/loop`): they are now left running through updates and low memory, where being restarted or shut down could silently lose the wakeup
* Changed `/model`, `/effort` and `/rename` sent from `claude agents` to a busy background session to apply right away, without a confirmation, instead of when the turn ends
* Changed the Claude apps gateway's minimum supported PostgreSQL version from 14 to 11
* Changed the interactive session's WebSearch budget to refill over time (100 calls/hour; `CLAUDE_CODE_WEB_SEARCH_REFILLS_PER_HOUR` sets the rate, 0 turns it off) instead of ending after 200 calls
* Changed `CLAUDE_CODE_DISABLE_ATTACHMENTS` so a repository's `.claude/settings.json` or `.claude/settings.local.json` can no longer set it; shell, user and managed settings still can
* Changed `claude plugin update` on a plugin loaded from a directory to print just its reason, without the "Failed to update plugin" prefix, as for built-in plugins
* Changed the built-in `gh api` in cloud sessions: a host other than github.com set in `GH_HOST` or `GH_REPO` is now refused (use `--hostname` or a full URL), and stderr notes requests to other hosts
* Changed the `claude-api` skill's Managed Agents examples to turn off the web tools unless the agent needs them and to use the `auto` permission policy
* Self-hosted runners: Changed `claude --environment <id>` to create its session through the current Sessions API; printed and JSON session ids keep their session\_… form
* \[VSCode] Changed message timestamps to show by default (turn them off with the Claude Code: Show Message Timestamps setting)
* \[Claude Tag] Changed the channel instructions limit to 8,192 characters instead of bytes, so non-English text gets the same room, and added a character count beside Save on the Configure page

**19 improvements**

* Improved MCP startup behind a network proxy: a server the proxy blocks (HTTP 403) is no longer retried three times
* Improved permission prompts from background agents to show the Ctrl+X Ctrl+K shortcut that stops all background agents
* Improved the built-in `plugin-authoring` skill: Claude now gives the one command another person runs to install a mod you made, and writes it in a README's install section
* Improved the reply to `/plugin` in the desktop app's Code tab: it now says where to install and manage plugins there
* Improved the Bash changed-files view: when a chained command includes git merge, pull or checkout, it lists the files without full diffs
* Improved the Claude apps gateway's log when an upstream's cloud credentials or connection fail: the warning now ends with the underlying cause
* Improved the error shown when a cloud session is started without a claude.ai sign-in: it now names `claude auth login` and /login and no longer blames API-key authentication
* Improved the Read tool's message for binary files: it now points Claude to a skill or a shell command that can read the format
* Improved the error shown when a git config file stops the `/ultrareview` upload: it is about half as long and says what kind of file is the problem
* Improved the errors shown when the `/ultrareview` upload refuses a checkout: each known cause now has its own message, with a way to fix it
* Improved the Claude apps gateway to log a warning during the last 30 days before the certificate it presents to the identity provider expires
* Improved Claude in Chrome: a `browser_batch` call now gets 90 seconds, up from 60, before it is reported as timed out
* Improved the Claude apps gateway's browser sign-in pages: brand fonts, centered layout, and dark mode
* Improved responsiveness while resuming large sessions: timers, input and rendering keep running while the transcript loads
* Improved the / and @ suggestion lists: the selected row now starts with a ❯ pointer, so you can see it without color
* \[VSCode] Improved Continue After Reload: tabs reopened after VS Code restarts its extensions now also finish a step the restart interrupted
* \[VSCode] Improved file pills in messages: hovering one now shows the file's path from the project folder, so same-named files can be told apart
* \[Claude Tag] Improved Claude's notice in your direct messages when your own Claude plan's usage limit is reached: it shows within seconds and says when the limit resets
* \[Claude Tag] Improved the earlier Claude in Slack app's reply when it can't start a session: it now says what failed and who can fix it, in full only once per thread

**131 bug fixes**

* Fixed requests failing behind proxies and gateways that reject one of Claude Code's beta headers with a status other than 400, or together with a second beta
* Fixed long sessions with hundreds of images getting stuck on "Request rejected as unprocessable by the model" errors
* Fixed a turn ending at once when the API's output content filter stopped a reply while Claude was still thinking; the request is now retried once before the error is shown
* Fixed resumed subagents and teammates losing their earlier thinking and prompt cache after receiving a message mid-run
* Fixed WebFetch silently dropping page text past 100,000 characters; it now says how much was unread and takes an `offset` to read on
* Fixed a crash ("Maximum call stack size exceeded") when a response nested lists or quotes thousands of levels deep
* Fixed `/rewind` not listing a prompt sent while Claude was still working
* Fixed scheduled tasks (`/loop` with an interval, reminders) silently not coming back on resume once the conversation was compacted; covers compactions made from this version on
* Fixed scheduled tasks set in the foreground never firing after a ← or `/background` hand-off, and recurring ones firing an extra run on every resume, respawn or fork
* Fixed headless `--json-schema` runs exiting non-zero with `is_error: true` on a `success` result when the connection dropped after the structured output was already delivered
* Fixed plan mode letting the auto mode classifier approve non-read-only connector tools that carry a server-pushed ask policy
* Fixed a project `CLAUDE.md`, rule or `AGENTS.md` symlinked outside the working directories loading under `permissions.blockReadsOutsideWorkingDirectories` or a `Read` deny rule
* Fixed URL allow and deny patterns with a wildcard inside an `xn--` host label matching differently from one process to the next
* Fixed an MCP server provided by your organization being relisted as your own after signing in or reconnecting, including from a late result in headless and SDK sessions
* Fixed `/ultrareview` dropping uncommitted changes without a warning on Windows when `git stash create` failed, and refusing them after a `git add -N` file was deleted or moved
* Fixed the `plansDirectory` setting's project-root check for paths that contain a backslash on macOS and Linux
* Fixed replies in very long Remote Control and cloud sessions that could appear a block at a time instead of streaming in
* Fixed the background daemon's log passing terminal control characters to the screen under `claude daemon run` and `claude daemon logs`; they now show as `\uXXXX` escapes
* Self-hosted runner: Fixed a crafted, very long line of a session's error output freezing the runner for several seconds
* Fixed a plugin hook with a `.catch` being unloaded, and its `.catch` skipped, when the hook kept the hooks worker busy on a prompt or tool call
* Fixed a mod's `turn.step` result listing a tool call that a mid-response model fallback had discarded
* Fixed a Cowork cloud session's reply sometimes never finishing when its container restarted just after Claude sent a message or a file
* Fixed `claude plugin validate` and plugin loading refusing a hooks module that destructures an option named like one of its top-level functions
* Fixed `/ultrareview` failing to upload uncommitted changes when `core.safecrlf=true` is set in git's configuration
* Fixed the effort level changing when a flagged message is retried on a fallback model that has a different level saved in settings
* Windows: Fixed multi-line `!` shell blocks in skills and commands failing when the file is saved with CRLF line endings
* Fixed Claude Code hanging until killed when a `/permissions` tab was clicked while searching in fullscreen mode
* Fixed conversation compaction sometimes failing with a "null is not an object" error
* Fixed plugin hooks reading an empty `answer` on `turn.complete` for a subagent that hands its report back in auto mode
* Fixed a mod being unloaded without a message when a refresh followed its failed reload; its failure line now says the version loaded before is unloaded
* Fixed a mod's `prompt.submit` hook that drops a prompt after calling `next(e)` being ignored silently: the hook is now reported as failed, by name
* Fixed a mod's pane or band being redrawn without end when it followed its end over a tree that changed height at every drawing
* Fixed an image read on macOS and Windows being able to return a file outside what was approved, through a link swapped in mid-read
* Fixed a case where a user-installed mod could get an organization's plugin unloaded; the mod is now the one unloaded
* Fixed `disableClaudeAiConnectors` and `allowedMcpServers` URL rules not being applied to some MCP entries declared in `.mcp.json`, plugins or agents
* Fixed a mod's inline pane being redrawn without end when its tree changed height at every drawing
* Fixed an `@`-mention under the read block or `--restricted` being able to read a file outside the working directories through a link changed mid-read
* Fixed Esc in the agents view confirming "Press enter again to restart this session — it isn't responding"; Esc now just reopens the session
* Fixed agent view losing a background session's `/loop` run count, countdown and live status line after the session enters a worktree that it creates
* Fixed `claude agents` sessions in manual permission mode asking for approval to read an image pasted into a reply or a new agent's prompt
* Fixed a deny or ask rule missing a command or path whose name came from a variable set as a prefix on `declare`, `typeset`, `export` or `readonly`
* Fixed Read deny rules not applying to image paths pasted or dragged into the prompt, or to file names listed for an @-mentioned folder
* Fixed a case where a user-installed mod could make an organization's guard skip its check; such a mod is now unloaded
* Fixed plugin hooks stalling each redraw when a mod draws a long multi-line text holding non-Latin characters
* Fixed repeated Ctrl+X in the agents view deleting the whole next section after the bottom session of a section was deleted
* Fixed You should know writing its notes in English regardless of the `language` setting
* Fixed a freeze after sending some very long messages
* Fixed a slowdown when expanding the transcript (ctrl+o) or resizing over large tool output that contains non-ASCII characters such as arrows, dashes or box-drawing
* Fixed `claude respawn` re-sending an earlier message to a backgrounded session that has no saved transcript instead of starting it with an empty conversation
* Fixed Esc after an `n:` or Ctrl+F search in the agents view moving focus to a section header, where Ctrl+X twice would delete every session in the section
* Fixed `claude agents` saving a slash command it could not deliver to a stopped session and then running it by itself the next time that session restarted
* Fixed `/ultrareview` uploading uncommitted changes unfiltered for files under a git filter driver named `unset` or `unspecified`; the upload now stops and asks you to rename the driver
* Fixed auto mode denials suggesting a permission rule that would skip the classifier for a whole tool or that Claude Code would ignore
* Fixed `claude --teleport` and `/teleport` deleting the files in a folder that had replaced a tracked file of the same name when you chose to stash: the stash is now refused, and says why
* Fixed Esc confirming agent view's "Press enter again to restart this session fresh" prompt
* Fixed agent view's `/loop` run count freezing and its countdown disappearing after `/clear`; the count now restarts with the new conversation
* Fixed `--channels` permission relay: a reply ID that repeats within a session is now ignored instead of approving a different prompt
* Fixed `/chrome` "Reconnect extension" not restoring browser tools after a failed Chrome connection, and added an explanation when it can't (anthropics/claude-code#98135)
* Fixed mods staying off for people who reach Claude through a gateway (`ANTHROPIC_BASE_URL` with `ANTHROPIC_AUTH_TOKEN`) and have no Anthropic account
* Fixed replies sent from `claude agents` just after a background session crashed being refused after 2 seconds: they are now retried for up to 12 seconds while the session restarts
* Fixed slash commands and answers to a multiple-choice question that `claude agents` could not deliver to a running session being saved and sent by themselves the next time it was restarted
* Fixed sandboxed commands that pipe a heredoc into another command (`cat <<EOF | python3`) asking for approval on every run
* Fixed `claude agents` failing with "Couldn't restart the background service" and background sessions stopping after a Homebrew upgrade (takes effect from the upgrade after this one)
* Fixed agent view's "restart this session fresh" re-sending an earlier message from the session instead of starting with an empty conversation
* Fixed Bash permission checks auto-approving some read-only commands (such as `rg` or `git grep`) whose arguments the shell would still expand as wildcards; these now prompt for approval
* Fixed `claude plugin test` refusing to run after an upgrade because of an out-of-date saved setting
* Fixed Bash permission checks auto-approving certain commands whose variable names zsh reads differently from bash; these now prompt for approval
* Fixed a short form of a `git clone` option keeping the sandbox exemption from a git pattern such as `git *` in `sandbox.excludedCommands`; it is now treated like the long form
* Fixed the first feature-flag request of a session ignoring a proxy or API endpoint set in a project's settings
* Fixed `/ultrareview` of a local branch silently leaving uncommitted work out of the upload in a repository that keeps its branches outside `.git` (git 2.54+); it now refuses with an explanation
* Fixed cloud sessions staying asleep after a container restart lost a pending `/loop` wakeup or scheduled task; Claude is now told and can schedule it again
* Fixed the Claude apps gateway's retention sweep deleting a returning developer's identity row refreshed at the same moment, on PostgreSQL versions without the November 2025 fixes
* Fixed sandboxed Monitor tool commands skipping the permission prompt under sandbox auto-allow; they now follow your permission rules
* Fixed the Claude apps gateway failing to start when the certificate it presents to the identity provider has an empty subject
* Fixed the Claude apps gateway exiting with a bare "Invalid URL" when `store.postgres_url` can't be parsed; the error now names the setting and says what the URL may hold
* Fixed background agents failing with "Agent stalled" and Workflow tool subagents restarting from their prompt when a Mac woke from sleep
* Fixed slow or failed startup since 2.1.285 under SDK hosts such as the VS Code extension when managed settings deny reads of many paths on a slow filesystem (notably Windows drives under WSL)
* Fixed a response interrupted by computer sleep being treated as a stalled stream on Bedrock, Vertex, Foundry, and custom gateways
* Fixed a freeze before the first request and in the `/sandbox` Config tab on Linux and WSL when a sandbox read rule such as `~/**/.env` covers a large folder
* Fixed skills not being found when asked for by the name in SKILL.md when their folder has a different name (for example a non-English name): the skill listing now shows both names
* Fixed a plan written in plan mode being lost when a cloud session's container restarted before the plan was presented
* Fixed the Bash tool occasionally losing shell aliases, functions and plugin PATH entries for a whole session when its first command ran seconds after startup on a new config directory
* Fixed unbounded memory use when an HTTP MCP server sends a very large response
* Fixed artifact operations failing in a Claude Code run started from inside a cloud session (for example `claude -p` run from the Bash tool)
* Fixed files sent from remote sessions sometimes being refused as "not the one approved" when four or more were sent at once
* Fixed plan mode not being restored when resuming a session with `--continue` or `--resume <session-id>` in the terminal
* Fixed a marketplace named after another GitHub marketplace's download folder stopping that marketplace from downloading
* Fixed automatic compaction giving up with "Prompt is too long" when a Mac went to sleep while it was running
* Fixed the rewind menu (Esc Esc / `/rewind`) freezing for hundreds of milliseconds per keypress when the conversation contains a very large pasted stack trace or source file
* Fixed a subdirectory's AGENTS.md not being attached when a file under it is @-mentioned
* Fixed self-hosted runner sessions resumed after a stopped runner failing with "missing but already registered worktree" when the sessions folder is a relative symlink
* Fixed a freeze when the secret scan or a permission prompt met long token-like text
* Fixed Bash permission checks not applying Read deny rules or the outside-directory read block to a wildcard in some option values of read-only commands
* Fixed `CLAUDE_CODE_USER_DIALOG_TIMEOUT_MS=5m` being read as 5 ms and cancelling remote dialogs at once; values with a unit suffix now fall back to `dialogExpiry`
* Fixed a stall when an MCP server's tool listing contains very long runs of combining characters
* Fixed two pastes that overlap in one prompt being sent to the model partly as typed text instead of as one pasted block
* Fixed Claude in Chrome's browser picker showing a message meant for Claude when the chosen browser is no longer connected, and the VS Code dialog's list going stale after a switch
* Fixed background subagents losing write and Bash access in their worktree after the main session enters or exits a different worktree
* Fixed background commands, the agents view and daemon workers sending telemetry and a feature-flag request to Anthropic behind a Claude apps gateway when no managed settings on the machine force gateway login
* Fixed `--restricted` (and `CLAUDE_CODE_RESTRICTED=1`) sessions opening the cross-session messaging socket
* Fixed sessions moved to the background while idle reopening as "no saved transcript" after a restart or idle cleanup; they now resume their conversation
* Fixed background workers honoring `--allow-dangerously-skip-permissions` on respawn without the bypass-permissions disclaimer having been accepted
* Fixed Claude replying in an endless loop when a plugin's async Stop hook passes an unquoted script path under a folder with a space, such as Application Support
* Fixed a freeze of several seconds when secret masking met very long unbroken text
* Fixed some permission rules and safety checks not being applied to a tool call after a PreToolUse hook rewrote its input
* Fixed first launch asking to pick a login method again after `claude auth login` or with a credentials file already in the config directory
* Fixed file names containing line breaks being displayed incorrectly in file tool errors and permission prompts
* Fixed a large paste expanded in place being sent to the model as typed text after the next keystroke when it held accents stored as separate characters, as macOS file names do
* Fixed macOS `/login` reporting success when the keychain refused the new login and kept an old one it could not remove
* Fixed SDK hosts using `--include-partial-messages` seeing a reply stay open after the turn ended when its stream was cut, interrupted or fell back to non-streaming
* Fixed sandboxed Bash commands on Linux running `ConfigChange` hooks and reloading settings mid-command when `.claude/settings.json` or `.claude/settings.local.json` does not exist
* Fixed errors reading "Premature close" instead of naming the missing program when a tool Claude Code runs, such as git or gh, is not installed (macOS, Linux)
* Fixed `/loop` and other recurring session-only scheduled tasks running an extra time after a sandboxed Bash command on Linux or after `.claude/scheduled_tasks.json` was deleted
* Fixed edits to the file a symlinked settings file points at running without the settings-file permission question
* \[VSCode] Fixed a blank chat you never typed into keeping a background Claude process running after you open a saved conversation in its place
* \[VSCode] Fixed settings dialogs blaming a timeout when Claude Code stopped unexpectedly during a save
* \[VSCode] Fixed the branch switch dialog offering to switch when it could not check for uncommitted changes
* \[VSCode] Fixed a permission prompt that arrived behind an open dialog taking keyboard focus, so a key pressed in the dialog could answer it
* \[VSCode] Fixed sign-in and new sessions giving no clear reason when Claude Code cannot find or start its program
* \[VSCode] Fixed the agent map showing a nested sub-agent with "Tool calls (0)" and placing the agents it starts under the main agent
* \[Cloud sessions] Fixed turning off prompt suggestions through a cloud environment's environment variables having no effect in new cloud sessions
* \[Cloud sessions] Fixed the working indicator in a cloud session spinning on for several seconds after Claude's reply had finished; it now stops with the reply
* \[Cloud sessions] Fixed History on a never-run routine's page still saying "No runs yet" after you pressed Run now; it now shows the new run
* \[Cloud sessions] Fixed an unarchived cloud session looking as if Claude were still working until you sent another message
* \[Remote Control] Fixed a computer that just started Remote Control taking up to a minute to appear in the Remote Control menu of a new session; it now appears within seconds
* \[Claude Tag] Fixed members with the Claude Tag Admin permission getting "Couldn't load memory files" on the Activity page's Memory tab; they can now read workspace and channel memory
* \[Claude Tag] Fixed a workspace guest's Confirm on a Claude settings card in Slack removing its buttons for everyone; only the guest sees the refusal, and members can still confirm or cancel
* \[Claude Tag] Fixed scheduled routines in Slack channels running on a model other than the channel's default; each run that starts a new session now uses the current default model
* \[Claude Tag] Fixed GitHub repositories in an access bundle attached by a channel-name rule being refused in the channels the rule covers; Claude can now add, list and clone them there
* \[Code Review] Fixed blocking review comments sometimes opening with a "nit" label that contradicted their severity
* \[Code Review] Fixed tips to comment "@claude review" being posted on fork and Manual-mode pull requests in organizations that have turned Code Review off

**2.1.289**

October 3, 2026

**Added**

* Added `agent.spawn` for teammates, one agent id across plugin hook events, and idle and waiting states in `$.agent.list()`

**Changed**

* \[VSCode] Reverted a 2.1.288 change to `claude auth status` that may have made sign-outs more frequent

**Improved**

* Improved how quickly large files open in a plugin code pane by laying the highlighted view out once at its final width
* Improved the line a mod's author sees when its band or pane fails to draw: it names the mod and says nothing was drawn

**23 bug fixes**

* Fixed a deny or ask rule on a nested part of a compound shell command not holding over a user-installed mod's approval on managed machines
* Fixed the terminal freezing on short code blocks with many unclosed `<script>` tags or deeply nested `${` substitutions
* Fixed `Read` deny rules not applying to files @-mentioned, changed, or selected in the IDE through a symlink
* Fixed `plugin list`, `plugin eval` and `plugin update` showing a stale copy of a plugin installed from a local folder marketplace, and hot reload for a symlinked `--plugin-dir`
* Fixed installed mods not loading in the first session after an upgrade
* Fixed a plugin's rows above the prompt showing a stale row while the Background tasks dialog was open in fullscreen
* Fixed plugin panes drawing nothing when a link used a localhost address, an `@` in its path, an uppercase host or a `file:` path
* Fixed a user-installed plugin being able to rewrite the descriptions of an organization-managed MCP server's sign-in tools
* Fixed a freeze or forced quit at launch when a plugin drew a Box with a border style the terminal does not know
* Fixed supervised and background sessions ending when a plugin's on-screen handler threw asynchronously
* Fixed sessions ending with an interface error when a plugin region with no height kept growing
* Fixed Bash deny and ask rules missing a command behind an environment variable prefix with an expanded value (e.g. `TZ="$HOME" rm -rf build`) when the sandbox auto-allows commands
* Fixed a Bash deny or ask rule being skipped under sandbox auto-allow when a bare variable assignment came before the command
* Fixed `claude plugin validate` skipping the plugin when the folder also holds a marketplace manifest
* Fixed sessions ending with "unrecoverable interface error" when a value a mod's `ui.render` hook wrote made a row throw while drawn; the engine now draws its own row instead
* Fixed text with a tab, a stray escape and a C1 control, or a short text with a tab and CRLF line endings, drawing over the rows below it
* Fixed right-aligned content in a mod's pane or band drawing under the close mark or `[-]`, which now also keep one column in from the terminal's edge
* Fixed a mod's `Client` that fails while drawn taking down everything the mod drew around it; it now fails alone and raises `ui.fault`
* Fixed `claude plugin validate` failing an Anthropic marketplace's own plugin and listing a clean `plugin.json` in `--json`
* Fixed a mod's band that fails to draw briefly telling the cards under it to step aside
* Fixed a failed plugin component showing `Error` or nothing as its reason when the failure carried no message
* Fixed published artifact pages freezing or crashing the reader's browser tab on short code blocks with many unclosed `<script>` tags
* Fixed a mod's Client region staying failed for the whole session after the terminal threw while drawing it

**2.1.288**

October 2, 2026

**Added**

* Added `$.ui.selection()` for mods: returns the text you last selected in fullscreen mode and, when the selection lies within one transcript row, that row
* Added a built-in `gh api` to cloud sessions whose image has no GitHub CLI, and fixed the built-in sending control characters from file names, jq filters or GitHub errors to the terminal
* Added recovery for a prompt cleared with Ctrl+C: pressing Up on the empty prompt brings the draft back, including pasted text and images
* Added a re-authenticate prompt when an MCP server asks for more OAuth scope during a tool call
* Added `--max-findings <n>|all` to /code-review to report more or fewer findings than the usual limit; the choice is reused until you pass `--max-findings default`
* Added Ctrl+F to find a session by name and Alt+↑/↓ to jump between groups in the agents view; both, and rename, can be rebound in keybindings.json
* Added a screen reader mode announcement of the new permission mode when you approve a plan, including with Shift+Tab

**Changed**

* Changed the background command time limit to apply only in unattended sessions (`-p`, Agent SDK, CI, cloud); terminal, desktop app and VS Code sessions have no limit
* Changed the client-side auto mode classifier to ignore an `ANTHROPIC_DEFAULT_SONNET_MODEL` pin that names Claude Sonnet 5.5 or Opus 5.5 and use Claude Sonnet 5 instead
* Changed `claude project purge` to `claude purge`; the old name still works and prints a notice
* Changed the agents view `n:` filter (and Ctrl+F search) so Enter opens the session whose name matches best instead of the top row
* Changed `/autocompact` to save the auto-compact window per model, so each model keeps its own setting when you switch
* Changed MCP URL prompts from servers that can't report when you're done to wait for "I'm done, continue" before the tool call continues, so you can finish in the browser first

**12 improvements**

* Improved auto mode: when a conversation grows too long for the client-side safety classifier to review, it is now compacted instead of prompting for, or failing, every tool call
* Improved screen reader mode: short announcements, such as a deleted word, now stay on screen until your next key press or until something above them on screen changes
* Improved screen reader mode: answered questions in question dialogs now say "answered" beside their box
* Improved the `/usage-credits` message shown to Team and Enterprise members whose organization has turned off usage credit requests
* Improved cloud sessions: a new conversation's first turn no longer waits for a stdio MCP server whose config sets `alwaysLoad: false`
* Improved "You should know" notes to say "we", "the main agent" or "you" depending on who was responsible for a decision
* Improved the error for an artifact database write refused at the database's size limit: it now states the limit and what frees space
* Improved Bash permission prompts to give a shorter reason when part of a command can't be checked before it runs
* Self-hosted runner: Improved the built-in `gh api`: a refused gh command now prints its `gh api` equivalent, `--paginate` follows every page of a repository's lists, and a nested `claude` no longer removes it
* Improved Remote Control's recovery from an expired server credential: sessions stay connected during renewal and are kept if it gives up after a server outage
* \[Claude Tag] Improved Claude to also follow a related Slack thread in another channel that it only read, so updates there reach the conversation that depends on them
* \[Claude Tag] Improved save errors on a channel's Configure page: too-long channel instructions now say to shorten them, and a save refused for lost access no longer says to try again

**64 bug fixes**

* Fixed mid-response API timeouts failing the turn: non-interactive sessions and subagents now continue from the partial response, and thinking-only responses are retried
* Fixed long conversations failing with "Prompt is too long" instead of auto-compacting when the last reply reported zero token usage
* Fixed `--resume` sometimes dropping files and other context that a compaction had just restored
* Fixed a resumed session sometimes not saving the last response of a turn, so that the next `--resume` showed the prompt unanswered
* Fixed resume occasionally loading a transcript cut short when the same session rewrote the file during the load
* Fixed resuming a conversation started on 2.1.286 or earlier dropping the model's earlier thinking
* Fixed session titles, memory recall and prompt hooks failing on Mantle or behind gateways that reject structured outputs; added `CLAUDE_CODE_DISABLE_STRUCTURED_OUTPUTS` to turn structured outputs off
* Fixed auto mode denials pointing Claude at a Bash permission rule when the blocked tool was not Bash
* Fixed auto mode on Bedrock and Mantle switching to the local classifier for the rest of the session after a request to an older model, such as a WebFetch summary or a `sonnet` subagent
* Fixed cloud sessions that restarted on a newly picked model replying with that model after the server refused it
* Fixed Cowork cloud sessions staying marked as waiting for input after a WebFetch permission prompt for an unapproved URL went unanswered for five minutes
* Fixed prompt suggestions not appearing on a phone that joins a Cowork cloud session started on another device
* Fixed a mod's button sometimes running a different button's action when pressed on a view drawn before Claude Code restarted
* Fixed a plugin's pane showing nothing when one `Code` element held a diff that does not parse; it now draws as plain code
* Fixed plugin LSP servers receiving literal `${user_config.*}` and `${CLAUDE_PLUGIN_ROOT}` placeholders in `initializationOptions` and `settings` instead of substituted values or manifest defaults
* Fixed a plugin's `tool.call` hook making Bash fail and file searches read the wrong folder in subagents that run in a worktree
* Fixed `git-subdir` plugin installs failing, or caching an incomplete plugin, on older git (before 2.39, e.g. Ubuntu 22.04's 2.34)
* Fixed plugins loaded with `--plugin-dir` not showing "Configure options" in `/plugin`
* Fixed background sessions ending when a plugin was reloaded or disabled while one of its timers or reads was still running
* Fixed sandboxed heredocs with an unquoted delimiter (`python3 <<EOF`) asking for approval on every run under sandbox auto-allow when the body holds only plain text and simple `$VAR` references
* Fixed Bash tool permission check to prompt before a `BASHPID` assignment whose value the shell would evaluate as arithmetic, instead of allowing it silently
* Fixed fullscreen sessions exiting with "unrecoverable interface error" when opening the background tasks dialog while a plugin or mod showed rows above the prompt
* Fixed Claude reporting a message to another session as delivered when that session held it: the notice now says it wasn't delivered and names the session, and in SDK sessions Claude can now learn of it mid-turn
* Fixed OpenTelemetry `claude_code.tool.blocked_on_user` spans reporting `unknown` source or decision in `-p` and SDK sessions and for PreToolUse hook approvals
* Fixed permission asks that ended unanswered, in `-p` or on an interrupted turn, emitting no `tool_decision` event
* Fixed Edit and Retry in Cowork cloud sessions refusing a message sent before `/compact` even though its history was still saved
* Fixed unattended sessions (`CLAUDE_CODE_RETRY_WATCHDOG`) retrying for hours after a very long response stream failed; Claude Code now streams again, and gives up after three timeouts
* Fixed `/login` reporting "Login successful" when credentials could not be saved to secure storage; it now shows the failure, and offers a retry when the new login didn't take effect (anthropics/claude-code#73861)
* Fixed a Stop during Bedrock credential lookup sometimes moving the session to a fallback model instead of ending the request
* Fixed a second `gcpAuthRefresh`/`awsAuthRefresh` browser sign-in opening when a laptop wakes from sleep while another Claude Code process is signing in
* Fixed agent teams: a plugin-defined agent spawned by name now runs with its own prompt, tools, disallowedTools and effort instead of the defaults
* Fixed headless (`-p` / SDK) sessions occasionally ignoring SIGTERM when a supervisor such as `timeout` or systemd sends SIGCONT alongside it
* Fixed restarted cloud sessions restoring a model that the organization's enforced model list refuses
* Fixed MCP tool calls sometimes running twice when a remote server's result was over 16 MB or could not be parsed
* Fixed subagents in Claude Desktop's Code tab getting none of the tools of a user-configured MCP server named `memory`
* Fixed Claude in Chrome asking before every screenshot and page read on a site you allowed when auto mode is unavailable (such as with `disableAutoMode` or an older model); typing, navigation and JavaScript still ask
* Fixed `claude plugin install` failing for GitHub-source plugins on macOS and Linux machines with no GitHub SSH key: the clone now falls back to HTTPS and prints a notice
* Fixed `sandbox.credentials.files` entries on git config files not taking effect while `permissions.blockReadsOutsideWorkingDirectories` is on
* Fixed Claude leaving out your organization's design systems when starting slides or a design with the Artifact tool on Team and Enterprise plans or machines with managed settings
* Fixed the keyboard not working on Windows after Claude Code restarts itself (first sign-in to a Claude apps gateway, provider setup, `/tui`)
* Fixed a stall when launching an agent whose `tools:` lists very many `Agent(...)` entries
* Fixed sessions on Claude 3 Opus and Claude 3 Sonnet failing on every turn after a whole PDF entered the conversation
* Fixed the npm auto-updater reporting success when the platform-native binary failed to download and only the placeholder `claude` stub was installed
* Fixed Remote Control cleanup archiving a session that is still connected or was just re-attached by another Claude Code process
* Fixed `owner/repo` plugin marketplaces showing only the second attempt's error when both the SSH and HTTPS fetch fail; both errors are now shown, with the transport tried first on top
* Fixed path-scoped `.claude/rules` and nested CLAUDE.md files not loading when Write or Edit creates or changes a file in their scope (previously only Read loaded them)
* Fixed a dangerous `rm` (such as one on `/` or the home directory) inside a `bash -c` or `sh -c` script running without a prompt in bypassPermissions mode or under a shell allow rule (anthropics/claude-code#96300)
* Fixed LSP tool calls hanging indefinitely when a language server uses dynamic capability registration or stops responding; requests now time out after 60s (per-server `requestTimeout`)
* Fixed `idle_prompt` notification hooks firing while background agents are still running (anthropics/claude-code#93672)
* Fixed PreToolUse and PermissionRequest hooks being skipped when matching them failed or the tool's input could not be serialized to JSON; the call is now blocked
* Fixed the first request in a fresh environment or after a model switch using the built-in output limit and auto-compact window, not the server's; that request may now wait up to 1.5 seconds
* Fixed the "What should Claude do instead?" hint showing on the Interrupted row after sending queued messages with ctrl+enter
* Fixed `/login` in a `--bare` session running a sign-in the session never reads, which could replace your saved login; it now says which credentials work
* Fixed the InstructionsLoaded hook omitting agent_id and agent_type when a subagent's file access loads a rule or nested CLAUDE.md; rules and nested CLAUDE.md files loaded on file access now also report effort
* Fixed the Agent tool in `claude mcp serve` always reporting no available agents and rejecting every subagent_type
* Fixed the terminal cursor not following the typed text in the fullscreen transcript viewer's search and in `/theme`'s custom color search
* Fixed `/permissions` in screen reader mode: typing a rule's number now picks it instead of opening the search box
* \[VSCode] Fixed a claude.ai connector staying on "Needs authentication" after you authorize it: the MCP servers dialog now offers Check connection
* \[VSCode] Fixed the opt-in New Conversation shortcut (Cmd/Ctrl+N) starting a conversation in every visible Claude view instead of only the one you are in
* \[VSCode] Fixed the chat view resuming the next saved session after you archive the one it shows; it now starts a new conversation instead
* \[Cloud sessions] Fixed the Cloud sessions switch in Claude Code admin settings staying locked off while an unrelated security setting was loading or had failed to load
* \[Cloud sessions] Fixed pressing Stop while a self-hosted runner was still starting not cancelling the queued message, which could then run once the runner was up
* \[Claude Tag] Fixed Claude Tag admin settings offering a "Remove this scope" option, which always failed, on channels whose settings were created automatically
* Fixed `claude plugin test` reporting mods as turned off remotely when it had only read an out-of-date saved setting

**2.1.287**

October 1, 2026

**Added**

* Added Claude Mods: plugins may now modify deeper behavior
* Added You should know, a built-in mod where a side agent watches your back and flags things you or Claude might miss. Turn it on with `/plugin enable cc-plugin-you-should-know@builtin` (for first-party sessions with telemetry on)
* Added an `n:<text>` filter to the agents view that matches session names and tasks; a filter now shows matches in collapsed sections and Enter opens the first match
* Added `prompt_text` to the OpenTelemetry `user_prompt` event, a copy of `prompt` for backends that nest dotted keys; drop or mask it wherever you drop or mask `prompt` (anthropics/claude-code#70763)
* Added URL prompts from MCP servers on the 2025-11-25 protocol, for example to sign in. If a server no longer connects after this update, add "bareElicitationCapability": true to its MCP config entry
* Windows: Added a startup warning when denying the Bash tool also turns off the PowerShell tool, so Claude has no shell tool
* Self-hosted runner: Added a built-in `gh api` (REST only) for sessions that use Anthropic-managed git on macOS and Linux machines where the GitHub CLI is not installed
* \[VSCode] Added "Run in background" to a running command or sub-agent, to move it to the background and keep working
* \[VSCode] Added the output of background shells and Monitors to their cards in the agent map

**Changed**

* Changed a shell write through a repo-committed symlink onto a sensitive file or out of the working tree to name where it lands and wait for a person, on lines with a `~` target too
* Changed Opus 4.7+ and Fable to use a 1M context window by default on Bedrock, Vertex, Foundry and the Claude apps gateway, with no `[1m]` suffix (`CLAUDE_CODE_DISABLE_1M_CONTEXT=1` keeps 200K)
* Changed replies from `claude agents` to arrive as queued messages; slash commands other than `/stop` sent while a turn is running now run when it ends
* Changed whole-tool `Bash` allow rules and allowing hooks to prompt for, not run, shell writes to files Claude Code's file tools refuse outright (the Anthropic profile store, the host credentials file)
* Changed right-click paste on Windows and Linux, and middle-click paste on Linux, to happen when the button is released; moving the pointer away before releasing cancels it
* Changed MCP server `alwaysLoad: false` to defer all of that server's tools behind tool search
* Changed screen reader mode to write new or changed lines without first pausing with the cursor at the start of the line; set `CLAUDE_AX_PREPARK_MS=50` to restore the pause
* Changed automatic model switches after a flagged message to keep your current effort level instead of the new model's default
* Changed waiting permission prompts to show oldest first, so a new prompt no longer covers the one you're reading (prompts with a countdown still open on top)
* \[VSCode] Changed the Claude in Chrome "Enabled by default" switch to also connect the editor's own sessions, which still ask before browser actions

**20 improvements**

* Improved `/config`: settings that cycle show ‹ › and step both ways with ←/→, narrow terminals stack each value under its label, and PgUp/PgDn page the list
* Improved plugin marketplace errors to say in plain words why a marketplace was ignored or refused, and what to do
* Improved plugin listings to note when a plugin's dependencies were not installed, and updating a plugin now retries an install that did not finish
* Improved the Claude apps gateway's error when Amazon Bedrock rejects a model ID: developers now see which model is unavailable, and the gateway log names the ID that was sent
* Improved SDK sessions so a message sent with priority "now" no longer cancels a running web fetch or web search; it keeps loading in the background
* Improved `/memory`: the left and right arrow keys now flip its on/off settings, such as Auto-memory
* Improved `/skill` names typed mid-message: Claude is now told they are skills, including `disable-model-invocation` ones
* Improved the contrast of the prompt input border in light themes and of the ❯ before your earlier messages
* Improved delivery of files Claude sends from cloud sessions and Remote Control: an upload that fails on a timeout, a network error or a 502, 503 or 504 is now retried once
* Improved what Claude says when a file cannot be sent for a reason that may be temporary: it now mentions that you can ask for the file again in a few minutes
* Improved the prompt for a held message from another session to show the message between dashed lines, matching other permission prompts
* Improved MCP and other tool permission prompts to show the tool call between dashed lines, matching file edit prompts
* Improved MCP startup in headless mode: a remote server whose first connect fails transiently is now retried without waiting for the slowest server to finish connecting
* Improved files Claude sends from a remote session: large files now stream from disk instead of being read into memory, and a file over the size limit is refused with the server's limit named
* Improved the explanation Claude gives when the server refuses a file it sends from a Remote Control or cloud session, such as an oversized image
* Improved handling of large MCP tool results: less memory, smaller session files, and no extra upload to count tokens for results far over the limit
* Windows: Improved Bash tool speed by removing a subshell that ran before every command
* \[VSCode] Improved the Manage plugins dialog: a failed marketplace add, remove or refresh now says what went wrong
* \[Claude Tag] Improved Claude's task list in long Slack threads: background work no longer reposts it as a new message on its own, so people following the thread aren't notified
* \[Code Review] Improved the failed-review card on a pull request whose conversation is locked: it now says the lock blocked the review and that nothing was posted or charged

**67 bug fixes**

* Fixed fast mode staying off in remote sessions owned by an agent with no user account, even when the organization allows it
* Fixed Remote Control not receiving messages for minutes at a time when a reconnect request got no response; it now gives up after 30 seconds and retries
* Fixed hooks configured with `asyncRewake` waking Claude over and over with "found issues" notifications when the hook's script file is missing; the broken hook is now reported once
* Fixed tool heartbeats not reaching SDK hosts while the model's response stream was stalled with no data arriving
* Fixed Bedrock and Vertex startup model checks ignoring an enforced `availableModels` list, which could collapse `/model` to one Opus row
* Fixed the Claude in Chrome browser picker showing a JSON parse error when Chrome could not be reached
* Fixed picking Fable in `/model` on a claude.ai login saving the current version's id, so your saved default now follows the newest Fable like Opus and Sonnet do
* Fixed switching between Opus 5.5 and Sonnet 5.5 (`/model`, `opusplan`) rewriting earlier MCP tool announcements, which could drop earlier extended thinking
* Fixed Amazon Bedrock Guardrails blocks that arrive mid-response ending the turn with an API error instead of the guardrail's message when the reply began with thinking
* Fixed a dangerous `rm` (such as one on `/` or the home directory) losing its always-ask safeguard when the same command also redirected output to a `~` or wildcard path
* Fixed `claude -p` and SDK sessions repeating a model fallback on every later message after the model was switched while a reply was running
* Fixed a folder's CLAUDE.md being attached a second time after resuming a session or after a compaction
* Fixed background sessions that could not be reopened from `claude agents` after the agent exited and removed the worktree the session was started in
* Fixed `/advisor` pairing checks: Sonnet 5.5 can now advise Opus 4.7 and 4.8, and advisors the API would refuse are flagged up front instead of being silently dropped
* Fixed Bash permission prompts showing internal parser names such as "Contains simple_expansion" instead of a plain explanation
* Fixed a cause of fullscreen sessions on slow or busy machines exiting with "Claude Code exited after an unrecoverable interface error" while a scroll key was held in a long conversation
* Fixed organization per-tool permission ceilings being silently dropped for an MCP tool named `__proto__`
* Fixed Claude being told to page large MCP results saved as JSON with Read's offset and limit, which cannot split one long line
* Fixed the commit attribution reminder being delivered inside a tool result after a compaction
* Fixed screen reader mode leaving the cursor away from the typed text in search boxes (such as /resume and /permissions) and sign-in code fields
* Fixed screen reader mode refusing Enter with nothing typed on /rewind's summarize options, whose added context is optional
* Fixed screen reader mode showing a "Tab to amend" hint on approval prompts, where Tab does nothing
* Fixed screen reader mode listing arrow keys that do nothing in /permissions and /mcp, and saying "Select with numbers" in empty menus or while a search box has the keys
* Fixed screen reader mode leaving out the changed lines in file edit approval prompts and other diffs
* Fixed screen reader mode sending the `claude --teleport` progress screen, and an MCP form field while it is being checked, to the screen reader again on every spinner frame
* Fixed `CLAUDE_CODE_DISABLE_EXPERIMENTAL_BETAS` not removing the structured-output format from session-title and prompt-hook requests, which Bedrock-backed gateways reject
* Fixed screen reader mode leaving out the top lines of a second approval prompt, a changed /config row or the rejected-plan line when the previous screen was taller than the terminal window
* Fixed `--include-partial-messages` sending a cut-short reply's `message_stop` late or never, so apps could show the reply as still in progress
* Fixed `claude agents` sometimes not showing the permission prompt a background session is waiting on
* Fixed `/ultrareview` giving advice about `.git/info/attributes` when the upload stops on a committed `.gitattributes` it cannot read, such as one saved as UTF-16
* Fixed `claude remote-control` failing to register behind an HTTP proxy with a misleading "Check your organization permissions" error (anthropics/claude-code#97352)
* Fixed sandboxed Bash commands on Linux inheriting an open handle on the Claude Code executable
* Fixed the running-tool dot and three spinners still moving with the "Reduce motion" setting on, and /rewind's confirm screen updating its "ago" time while you type a note
* Fixed times in `claude agents` changing every second in screen reader mode; they now change at most every 10 seconds
* Fixed a revoked claude.ai login showing a generic `API Error: 401` instead of "OAuth token revoked"; in `-p` mode the error now starts with "Failed to authenticate"
* Fixed `/ultrareview` upload refusals advising you to copy a variable named by a repository's settings file into your own user settings
* Fixed `--output-format stream-json` and the SDK not streaming the turns of a `context: fork` skill run by typing `/<skill>` as the prompt, as they do for the Skill tool's fork
* Fixed /feedback and /bug: the pre-filled GitHub issue no longer includes your recent error messages, and the confirmation screen now lists them as part of the report
* Fixed `claude plugin marketplace add --sparse` and `git-subdir` plugin installs failing with "transport 'http' not allowed" when the repository is served over plain http
* Fixed cloud sessions sometimes losing the earlier conversation when the session restarted while it was being compacted
* Fixed a plugin reload that overlapped the startup `--plugin-url` download corrupting the session's cached copy of the plugin archive
* Fixed `/desktop` quoting partial output when opening Claude Desktop timed out or printed too much output; the error now names the cause
* Fixed an MCP connector tool call occasionally running twice, or the connector's calls failing until restart, when its server changed which MCP protocol version it supports
* Fixed SessionStart hooks from synced plugins not running in new cloud sessions
* Fixed the transcript's "N hooks ran" summary and the verbose debug log's matched-hooks count including Claude Code's internal callbacks, so one configured hook no longer shows as two
* Fixed files Claude sends from cloud and Remote Control sessions failing when the upload finished just after the 30-second timeout; it now waits 35 seconds
* Fixed repositories added mid-session in cloud and SDK sessions not loading their skills and plugins, and loading CLAUDE.md late, after Claude changed directory
* Fixed PNG, JPEG and WebP images over 8,000 pixels on a side failing to send from a remote session; Claude now sends a scaled-down copy
* Fixed messages sent from the Claude apps with 17 to 20 attached files delivering only the first 16
* Fixed headless sessions reporting an MCP server as needing authentication after one refused call, even though later calls succeed
* macOS: Fixed Remote Control sessions started with `claude remote-control` stopping mid-turn when the Mac went to idle sleep
* Windows: Fixed interactive `claude` hanging or crashing with "Raw mode is not supported" when its input is piped or redirected; it now says why and exits (use `-p` for piped input)
* Bedrock, Vertex, Mantle: Fixed model availability checks under `CLAUDE_CODE_SKIP_*_AUTH` sending a different `Authorization` header than real requests when `ANTHROPIC_CUSTOM_HEADERS` repeats it
* \[VSCode] Fixed settings dialogs blaming a timeout when Claude Code's reply was too large to confirm a save
* \[VSCode] Fixed reopening a cloud session that the side bar already brought to this machine opening it again in a new tab; the side bar is shown instead
* \[VSCode] Fixed the side bar's Web tab not listing cloud sessions started after the window loaded; a failed load now says "Remote server is not connected" instead of "No web sessions yet"
* \[VSCode] Fixed a tab restored after a reload starting a second Claude process on a conversation the side bar already has open; it now shows the "still open somewhere else" notice
* \[VSCode] Fixed tool-row file links, session-list links and two hints showing in plain text
* \[VSCode] Fixed a background agent's still-running command showing as failed once the main turn ended
* \[VSCode] Fixed a user's own `/usage` or `/context` command opening the extension's dialog instead of running when picked from the command menu
* \[VSCode] Fixed file links in the plan preview tab doing nothing when clicked; they now open the file like links in chat replies
* \[VSCode] Fixed opening a tool's input or output in an editor tab failing with "Timeout waiting after 1000ms" on remote hosts such as WSL when the tab is slow to appear
* \[Cloud sessions] Fixed occasional failures to fetch from or push to GitHub when GitHub briefly refused a newly issued access token
* \[Claude Tag] Fixed Claude posting a failure warning, such as a spend limit notice, in a Slack thread when a background event like GitHub activity woke it and nobody was waiting on a reply
* \[Claude Tag] Fixed Claude Tag's spend limits page in admin settings leaving out recently created and private channels in organizations with many channels
* \[Code Review] Fixed finding comments and their "Why this was flagged" text stopping mid-sentence; they now end on a complete sentence
* \[Code Review] Fixed Code Review skipping a pull request after a new push when its review had failed twice on the previous commit; it now reviews the latest commit

**2.1.286**

September 30, 2026

**Added**

* Added a count such as "2 of 5" to the permission prompt when several permission requests stack up
* Added mouse support for the "N more" rows of lists in fullscreen mode: click one to jump to that end of the list, with hover and pressed states
* \[VSCode] Added bookmarks: save Claude's responses and keep them in view in a Bookmarks side panel
* \[VSCode] Added the questions Claude asks and your answers to the conversation: after you answer a question card, a Questions row shows each question with your picks
* \[VSCode] Added option previews to question cards in the chat panel: the highlighted choice's mockup or snippet shows beside or under the options
* \[VSCode] Added rows under a message that open to the terminal output, browser tab, browser instructions and selected code sent with it
* \[Claude Tag] Added an Add channel button to Claude Tag's spend limits page in admin settings, so a limit can be set on any channel, including a private one, from its channel ID or Slack link

**Changed**

* Changed prompts sent while nothing is running or queued to show in the normal text color right away instead of gray
* Changed how failed API requests are retried: one limit now covers a whole model call, so with the default retry settings a failing call sends at most 14 requests
* Changed `--bare` to connect only the MCP servers named on the command line, send the model no system reminders, and start no background tasks; under `--bare`, a shell command that reaches its timeout now stops instead of moving to the background
* Changed the send-now key (ctrl+enter) to move a skill's own shell command to the background instead of ending it
* Changed the WebFetch error for a rate-limited domain safety check to tell Claude not to retry it in a loop
* Changed plugin installs to refuse npm sources that are git repositories or folders, and to install plugin dependencies only from registry packages
* Changed list screens (`/artifacts`, `/mcp`, `/skills`, `/hooks` and others) to always line up each row's details in one column after the names
* Changed the overflow rows of lists to read "↑ N more" / "↓ N more" instead of "N more above" / "N more below"
* Changed `/hooks` to open on one list of your configured hooks grouped by event, so viewing a hook takes one Enter instead of three
* Changed the theme picker to a scrolling list that fits your terminal instead of pushing the preview off screen; number keys no longer pick a theme
* Changed `/exit`'s Remove worktree to run after Claude Code stops the servers and shells it started there, which on Windows could keep the folder from being deleted
* Changed the `claude-api` skill's Managed Agents examples to create environments with limited networking
* Removed the browser link from `/ultrareview` and `claude ultrareview` output
* \[VSCode] Changed Stop and Escape to end only the current turn; background agents keep running and can be stopped one by one from the agent map
* \[VSCode] Changed the "✻ Claude Code" status bar item to show in every window, so you can open Claude when no file is open
* \[Cloud sessions] Changed a routine's page to read "Due" with the scheduled time, instead of a next run time in the past, when a scheduled run is late and hasn't started

**16 improvements**

* Improved commit guidance: when your project or user skills include one named `verify`, Claude is now told to run it right before committing, except for docs-only and tests-only commits
* Improved send now (ctrl+enter) in a subagent's view: it now moves the subagent's running command to the background so your message is read right away
* Improved replies from background agents to your messages so they no longer open with a separate recap of what you said
* Improved claude.ai artifact link reads: WebFetch now asks the same questions as the Artifact tool's read (no artifact prompt while the session's network access is on, one per artifact while it is off), and an auto-mode yes no longer counts where only you can answer
* Improved fetch, skill, file read, sandbox network, Claude in Chrome, workflow script and notebook edit permission prompts to match the look of file edit prompts
* Improved Bash, PowerShell and Monitor permission prompts to show the command between dashed lines, matching file edit prompts
* Improved list scrollbars in fullscreen mode: in most lists the bar no longer shifts as the "N more" rows come and go, and it now has ↑/↓ arrows you can click or hold to scroll
* Improved the external editor (Ctrl+G): editors that take a line number now open on the line your cursor is on in the prompt
* Improved slash command suggestion responsiveness while typing when many skills or plugin commands are installed; command descriptions now match by word prefix
* Improved the output style picker: it now opens on your current style instead of Default, with each style's description on the line under its name; number keys no longer pick a style
* Improved `/hooks`: the closing line of a hook's detail screen now says "this hook" instead of "it"
* Improved the model fallback notice and the autocompact-thrashing error to say when a fallback dropped the context window from 1M to 200K tokens
* Improved responsiveness of SDK and `-p` sessions when a host re-sends an MCP server enable for a server that is already connected
* Improved the protocol page a Claude apps gateway serves at `/protocol`: it now says not to reject unknown input and matches what Claude Code sends today
* \[VSCode] Improved the Manage plugins dialog: it says when a turned-off plugin is still on because of other settings, and explains a plugin folder clash
* \[Claude Tag] Improved the titles of sessions started from Slack as shown on claude.ai: they now read as the words you typed, without Slack user IDs or escape codes

**49 bug fixes**

* Fixed several Claude Code processes and IDE extensions each opening a login browser when gcpAuthRefresh or awsAuthRefresh credentials expire
* Fixed `claude --resume` and `--continue` sometimes losing every turn after a batch of parallel tool calls when the earlier session crashed or was killed
* Fixed API 400 errors after a tool or hook returned an object, number or boolean instead of text, including in resumed sessions
* Fixed cloud sessions with very large histories never waking up because the container was stopped while the transcript was still loading
* Fixed the Claude apps gateway's spend meter pricing 1-hour prompt cache writes at the cheaper 5-minute rate, and counting only the first model call's input tokens on streamed turns that run a server-side tool such as web search
* Fixed macOS sessions still showing "Not logged in" or "Login expired" after `/login` succeeds in another Claude Code window when a leftover `~/.claude/.credentials.json` exists
* Fixed every turn failing when the Anthropic API refuses the model your default or a model alias resolves to: Claude Code now retries once on the previous model of the same tier
* Fixed Remote Control sessions (including `claude remote-control`) staying connected after your organization's policy turns Remote Control off; they now disconnect with a notice
* Fixed refusal and `--fallback-model` retries failing when the fallback model can't run fast; they now run at standard speed, with a one-time notice in interactive sessions
* Fixed headless sessions repeating the "MCP servers require authentication" reminder after a successful re-authentication when the MCP discovery cache is enabled
* Fixed `claude auth status` reporting a Console sign-in's stored API key as `claude.ai`; it now reports `api_key`, and the VS Code extension treats that session as an API key session
* Fixed `/status` listing an Anthropic profile beside an API key as if both were in effect; the profile is now marked as not in use
* Fixed Claude not being told when a file attached to a message sent over Remote Control did not arrive, and a file sometimes getting only 10 seconds for its last download try
* Fixed a Remote Control message that arrived while Claude Code was exiting being marked delivered and then never answered; it now stays queued for the session's next run
* Fixed MCP error messages showing a credential's value when "Bearer" or "Basic" came before its key name
* Fixed percent-encoded Bearer tokens being only partly masked in error messages
* Fixed redacted logs and transcripts showing a secret whose key name has an invisible character inside, such as a zero-width space
* Fixed logs and transcripts showing part of a URL password that contains punctuation such as `)`, quotes, `]`, `&` or a second `@`, or that runs past a `/` to a bracketed host such as `[::1]` in an ssh URL
* Fixed the session transcript in the zip that `/feedback` saves to disk containing invalid JSON lines after secret redaction
* Fixed MCP connectors listing no tools for up to a day after their server dropped the older MCP handshake
* Fixed a repeat MCP sign-in request from Claude replacing the pending sign-in link, which could stop that link from working
* Fixed `/usage` not crediting an MCP server for a tool call made while that server was still connecting or had only just connected, such as right after a restart
* Fixed plugins enabled on claude.ai occasionally going missing from Claude Code for a session after a transient server error
* Fixed a message typed into a running subagent showing twice in its transcript after the subagent read it
* Fixed subagent hand-back messages showing a raw task id instead of the agent's name when the subagent had no registered name
* Fixed foreground subagents sometimes missing the task-tracking tools (TaskCreate/Get/Update/List, TodoWrite) in sessions that have them enabled
* Fixed subagents spawned with worktree isolation loading the project CLAUDE.md and its imports a second time from the worktree copy on their first file read
* Fixed Workflow tool subagents being restarted from their original prompt when a connection stalled for a few minutes mid-response
* Fixed `/compact`, `/clear`, and `/rewind` typed while viewing a background agent's or teammate's transcript silently acting on the main conversation: a dialog now names the target and asks first
* Fixed background jobs showing done while waiting for your approval
* Fixed the commit attribution reminder being re-sent inside tool output when a model fallback lasts only one turn
* Fixed a click on the space between words of a collapsed row (such as "Thought for 4s") highlighting the row without expanding it in fullscreen mode
* Fixed a row with no details, such as an action row with a long name, pushing every other row's details to the right in list screens
* Fixed files with very long names not reaching a cloud session when attached to it
* Fixed plugin errors for a marketplace Claude Code refuses to load: they now say why and how to fix it instead of "not found"
* Fixed `/plugin`'s Discover tab showing a marketplace name unquoted in its "Checking … for new plugins" line when its rows already show that name in quotes
* Windows: Fixed `claude --bg` and the agents view refusing a folder that `claude` already trusts when its trust record was saved with different letter case
* \[VSCode] Fixed a second copy of a conversation opening in a tab when it was already open in the side bar; the side bar now switches to it
* \[VSCode] Fixed settings dialogs reporting a failed save, without re-checking, when Claude Code printed more than 1 MB of output
* \[VSCode] Fixed an endless "Teleporting session…" spinner when the extension stops responding
* \[Cloud sessions] Fixed an answered question card or approved tool call getting no reply when the session had gone idle after Claude sent a message
* \[Cloud sessions] Fixed clearing an organization environment's setup script in admin settings leaving new cloud sessions still running the old script
* \[Cloud sessions] Fixed the Runner actions menu on the self-hosted environments admin page closing on its own a few seconds after it opened
* \[Cloud sessions] Fixed routine runs whose cloud session never started showing as Succeeded in the Runs pane, the routine's page and the sidebar; they now show as Failed
* \[Cloud sessions] Fixed clicking an audio or video file in a cloud session's Outputs card opening an empty file search instead of playing the file
* \[Claude Tag] Fixed memory recall finding nothing in organizations that cannot use the default Sonnet model
* \[Claude Tag] Fixed a Slack channel losing its Claude settings when an Enterprise Grid admin moves it to another workspace and the first post afterward doesn't mention Claude
* \[Claude Tag] Fixed Claude in a Slack thread occasionally starting over on a fresh machine, losing work it hadn't pushed, when your reply answered a question it had just asked
* \[Claude Tag] Fixed public channel names on Claude Tag's spend limits page in admin settings showing as raw Slack IDs in larger organizations

**2.1.285**

September 29, 2026

**Added**

* Added `CLAUDE_CODE_DISABLE_WEB_FETCH` environment variable to turn off the WebFetch tool
* Added `claude --desktop` to open the Claude desktop app on the current directory, or on a session with `--continue` / `--resume <id>`
* Added `claude plugin configure <plugin>` to show a plugin's options and which are unset, or save new values read from stdin with `--values-stdin`
* Added `<server>.<key>=<value>` to `claude plugin install --config`, so a bundled `.mcpb` MCP server's own settings can be set at install time and it starts without visiting `/plugin` → Configure
* Added `allowedProviders` managed setting to limit which API providers a machine may use (Anthropic API, a custom endpoint, Bedrock, Mantle, Vertex AI, Foundry, Claude Platform on AWS, or a Cloud gateway)
* Added `CLAUDE_CODE_NONSTREAMING_TIMEOUT_RETRIES` environment variable to cap re-sends of a non-streaming fallback request that timed out
* \[VSCode] Added a note under a restored tab's last message when a window reload interrupted it and no reply will follow
* \[VSCode] Added a plugin options form to Manage plugins: installing a plugin that has options asks for the unset ones, and a gear on its row changes them later
* \[VSCode] Added an on-demand diagnostics tool so Claude in the panel can read the Problems panel's current errors and warnings at any time, not only right after it edits a file
* \[Claude Tag] Added direct messages with Claude for members on an Enterprise plan Standard or Usage-Based Chat seat who also have Cowork; a seat that includes Claude Code is no longer required

**Changed**

* Changed MCP tools so a tool that sets its own `_meta['anthropic/alwaysLoad']` to false stays deferred when its `--mcp-config`, Agent SDK or plugin server is set to `alwaysLoad`
* Changed background Bash and PowerShell commands to stop after a time limit (their `timeout` with `run_in_background`, default 30 min, max 2 h); Claude is notified when one is stopped
* Changed Code Review's pull request reviews and `/ultrareview` to run when `disableWorkflows` is on, unless the machine running the review has it set by its own administrator (MDM or the managed-settings file)
* Changed sessions behind a custom `ANTHROPIC_BASE_URL` to use the 1M context window of models that have one (Opus 4.7+, Sonnet 5+, Fable); run `/autocompact 200k` if your gateway stops at 200K
* Changed Team and Enterprise sessions, and sessions whose sign-in plan Claude Code can't determine, to withhold WebFetch until the organization policy loads if it couldn't be loaded at startup
* Changed /memory so that Auto-memory can no longer be turned on from a background session or from a session one of Claude Code's own tools started; turning it off there still works
* Changed the one-time offer to make auto mode your default permission mode to also show on third-party providers and with telemetry off, when your user settings default to another mode
* Changed `claude -p` and Python Agent SDK sessions on third-party providers or with telemetry off to start in auto mode when no permission mode is configured, like interactive sessions; `--permission-mode` still overrides it
* Changed Bedrock, Mantle and Claude Platform on AWS requests to a base URL with a non-default port to include the port in the SigV4-signed Host header
* Changed the MCP server name `widgets` to be reserved in cloud sessions and on self-hosted runners: your own server under it, or a close spelling such as `widgets_`, no longer loads, so rename it
* Changed `/ultrareview` on macOS and Linux to leave symbolic refs out when uploading a local checkout; a checkout whose current branch is a symbolic ref is now refused with an explanation
* Windows: Changed project and local settings `env` to no longer set `ALLUSERSPROFILE`, `SystemDrive`, or the `CommonProgramFiles` variables; set them in user or managed settings instead
* Changed `/tasks` to fold background work Claude Code runs for itself under one "System tasks" row; press Enter on it to show those tasks
* Changed `/ultrareview` on macOS and Linux to require git 2.31 or newer to upload a local repository; checkouts made with `--separate-git-dir` are now refused instead of being uploaded with an older method
* Changed `/ultrareview` uploads on macOS and Linux to send a partial clone as a working-tree snapshot on git 2.31 or newer, instead of falling back or refusing when git's version looked too old
* Changed `/ultrareview` uploads on macOS and Linux to refuse, instead of fetching, a partial clone missing some of its working tree's files on older git versions; a clone made without `--filter` uploads
* Changed Bedrock, Vertex and Mantle start-up model checks to identify themselves as Claude Code, like other Claude Code requests
* Changed `claude mcp get` to hide the command, arguments, and environment values of stdio MCP servers provided by plugins; variable names are still shown
* Changed `/claude-api` so it can no longer be run from Remote Control clients
* Changed `/config chrome=true` to direct you to the /config panel instead of enabling Claude in Chrome by default; `/config chrome=false` still turns it off when it was on
* Changed sandbox settings so project settings cannot widen or turn off an admin-required sandbox, replace the proxy behind a managed deny list, extend a strict allowlist, or reopen managed read-denies
* \[VSCode] Changed the Manage plugins dialog to ask before removing a marketplace or turning off a plugin that your project's shared `.claude/settings.json` turns on
* \[Cloud sessions] Changed `MCP_DISCOVERY_CACHE=1`, when set in your cloud environment's variables rather than a settings file, to reuse your connectors' tool lists after a session restart; other MCP servers are no longer cached and connect at startup

**17 improvements**

* Improved Claude in Chrome: the native host now reports your computer's name, so connected browsers can be labeled by computer instead of "Browser 1" / "Browser 2"
* Improved Bedrock and Vertex AI sessions to switch to an older available model of the same tier, instead of failing, when an admin removes access to the default model; session titles and summaries now fall back with it
* Improved plugin marketplace errors to name why a git address is refused instead of citing enterprise policy
* Improved validation of git URLs for plugins, marketplaces and the current repository's remote
* Improved Artifact tool results: they now suggest publishing in the same step as writing or editing the page, which can save a round trip
* Improved Remote Control: a `/btw` side question asked of a session hosted by an app such as Claude Desktop now sees the turn in progress, not only the last finished one
* Improved pictures Claude sends as BMP, HEIC, HEIF, AVIF or TIFF files: the Claude apps now show a preview where Claude Code can convert them
* Improved subagents in auto mode: a subagent's run now ends as soon as it hands its report back to its caller, instead of taking extra turns that reach no one
* Improved Bedrock and Vertex start-up model checks: models your account cannot use are now remembered for up to a day instead of being re-checked on every launch
* Improved Artifact tool publish results to use fewer tokens: the note on updating an artifact is shorter, and where to find your artifacts is no longer repeated after every publish
* Improved SDK liveness during a non-streaming fallback request: with partial messages on, a `ping` stream event is now sent every 30 seconds on the Anthropic API, Claude Platform on AWS and gateways
* Improved `/resume` and `claude --resume` on a session that is running in the background: they now open that session instead of refusing, and a prompt given with `claude --resume <id> "prompt"` is sent to it as its next turn
* Improved per-turn performance when many permission deny rules and MCP tools are configured
* Improved responsiveness when leaving the ctrl+o transcript view in long sessions when fullscreen rendering is off
* Improved Bedrock, Vertex and Mantle start-up model checks to send the same User-Agent, x-app and session ID headers as regular requests
* \[VSCode] Improved the Manage plugins dialog: a failed plugin action now opens a popup that explains it and, where there is one, offers the fix
* \[Code Review] Improved the Code Review check run to say when your repository's REVIEW.md wasn't applied, for example on a very large pull request or when REVIEW.md is a symbolic link

**86 bug fixes**

* Fixed `claude -p` with `CLAUDE_CODE_FORK_SUBAGENT=1`: a subagent's own Agent call now runs in the foreground, so the subagent gets the child's result
* Fixed plugin and marketplace installs and updates over SSH ignoring the ssh program set in `GIT_SSH` or in your git config's `core.sshCommand`
* Fixed Claude Code refusing to start when the OS denies reading the managed settings file; it now warns and starts without that file's policies. Other read errors and unparseable files stop every session
* Fixed cloud sessions that restarted after their conversation was compacted refusing the next update to an artifact the session had already read or published
* Fixed `claude plugin disable` and `enable` with a full `name@marketplace` id changing a settings entry in another letter case instead of the installed plugin's own
* Fixed files attached to a message sent over Remote Control being left out after a single failed download; a network error, timeout or server error is now retried up to twice
* Fixed switching models mid-session with a `set_model` request (such as the Agent SDK's `setModel`) leaving the new model on the built-in output-token limit and auto-compact window until restart
* Fixed redacted logs and transcripts showing part of a URL password that contains `@`, or all of it when the URL writes its `@` as `%40`
* Fixed SSH passphrase and new-host prompts from worktree and `/teleport` fetches taking over the terminal; these fetches now fail fast instead of asking
* Fixed switching off an MCP server added mid-session in SDK and `-p` sessions leaving its tools available
* Fixed `claude -p --permission-prompt-tool`: a background subagent's permission request now goes to the prompt tool instead of being auto-denied
* Fixed `claude mcp list` and `claude mcp get`, and the not-found error of `claude mcp remove`, `login` and `logout`, printing line breaks and terminal escape sequences from MCP server names and values
* Fixed sandbox auto-allow asking for approval on every run of many inline scripts (`python3 -c`, `node -e`) just because they contain `=`
* Fixed fork subagents not keeping the session's plan mode or `dontAsk` mode: a fork now runs under its parent's permission mode and cannot exit plan mode
* Fixed `claude remote-control --help` saying `--[no-]chrome` defaults to the machine's `/chrome` setting; spawned sessions keep Claude in Chrome off unless `--chrome` is passed
* Fixed background subagents in auto mode prompting a second, redundant reply after each report
* Fixed cloud session creation and `/remote-env` reading only the newest 20 of an account's environments
* Fixed Remote Control marking a message as read as soon as it arrived instead of when Claude started on it, and losing a message still queued when the terminal quit (it now arrives on the next resume)
* Fixed installing a plugin with `claude plugin install` or `/plugin` putting it into an installed plugin's cache or data folder when their ids differ only in `.`, `-`, `@` or (macOS, Windows) capitals; the install is now refused
* Fixed hooks and SDK permission callbacks seeing a missing or outdated plan on ExitPlanMode when the plan was written in the same response
* Fixed the first reply in cloud sessions arriving tens of milliseconds late, a regression in 2.1.283
* Fixed sessions that authenticate with `ANTHROPIC_AUTH_TOKEN` against the Anthropic API never loading the organization's policy
* Fixed a failed `agent()`, `parallel()` or `pipeline()` call that a workflow script awaits later, or not at all, being treated as an unhandled promise rejection, which could end a background session
* Fixed synchronous hooks hanging Claude Code while a background process the hook started (for example `some-daemon &`) kept its output open; the hook now finishes shortly after its own process exits
* Fixed WebFetch reporting a rate-limited domain safety check as a network or enterprise policy block
* Fixed the fullscreen ctrl+o transcript freezing briefly when opened on turns with hundreds of file reads or searches; tool calls still running when the transcript opens now show their results when they finish
* Fixed Amazon Bedrock mid-stream `modelTimeoutException` and `serviceUnavailableException` errors showing a raw JSON body instead of the error message
* Fixed `/autofix-pr` and `/schedule` saying the Claude GitHub App is not installed on a repository whose install status had not been checked yet
* Fixed dismissing a row (x) in `/artifacts` unlinking its file from the artifact, so publishing the same file again created a new artifact instead of updating it
* Fixed Artifact tool publishes after a conversation rewind (Esc Esc) overwriting a file's newer content that Claude had read only in the rewound turns; the publish is now refused until Claude re-reads the file
* Fixed an `Artifact` allow rule ("don't ask again") letting the Artifact tool publish a file outside the working directories without asking; add the file's folder with `--add-dir` for the rule to cover it
* Fixed `/cost` and SDK `modelUsage` reporting a turn under the wrong model when the server answered a refusal with a different fallback model than the client expected
* Fixed the Artifact tool so that publishing a page no longer lets Claude overwrite its source file without re-reading it when Claude's earlier read was cut short or the file had changed since
* Fixed auto mode skipping its classifier for Artifact tool asset uploads and reads of someone else's artifact when you had approved that artifact earlier in another permission mode
* Fixed a misleading "core.worktree is set" error from `/ultrareview` when the project folder briefly could not be read
* Fixed `/ultrareview` on macOS and Linux failing to upload the working tree from a git worktree whose per-worktree config sets `core.longpaths`
* Fixed the Artifact tool sometimes reporting a publish as a conflict with another session after retrying a temporary server error, when the first attempt had actually succeeded
* Fixed `/ultrareview` uploads including uncommitted changes to credential files whose name has a colon before the extension, such as `server:8443.key`
* Fixed a rare auth failure when two sessions recover a login refresh lock left by a crashed process at the same time
* Fixed the PowerShell tool's permission check skipping deny and ask rules, and caching that failure for later checks, when its command parser failed to start (for example when the machine was out of memory)
* Fixed `/ultrareview` uploads on macOS and Linux running slowly on some unusual file names, and their credential-file check missing file or folder names with many backup or editor marks
* Fixed a cancelled shell command or hook still starting, and running to its end, when the cancel arrived while it was being set up
* Fixed vim mode: after editing in the external editor (Ctrl+G), `x` or `r` in NORMAL mode no longer breaks a pasted-text placeholder at the end of the prompt
* Fixed responses blocked by the API's output content filter being re-sent and retried, sometimes for minutes, instead of showing the filter's error right away
* Fixed plugins silently skipping a bundled `.mcpb` MCP server that still needs configuration: `/plugin`, the install message and `claude plugin install` now say so and point to Configure
* Fixed compacting or resuming a session failing, opening without its history, or crashing when its saved transcript holds a compaction marker or loop wakeup entry with missing or malformed fields
* WSL: Fixed `/ultrareview` refusing to upload a checkout on a Linux volume when a changed file's name has a colon or ends in a dot or space
* Fixed `CLAUDE_CODE_RESUME_INTERRUPTED_TURN` re-running a turn that had ended at `--max-turns`
* Fixed sign-in that could wait forever after the browser showed success
* Windows: Fixed `/ultrareview` uploading a linked worktree of a repository rooted at your home folder in some cases
* Fixed cloud sessions reporting the uploads folder as missing before any file had been uploaded
* Fixed a reply sent from `claude agents` to a background session waiting on a permission prompt sometimes approving the pending command
* Fixed `claude attach`, `logs`, `stop`, `respawn` and `rm` starting a new session with the command name as its prompt when options came before it, such as from a shell alias
* Fixed `claude mcp list` leaving out WebSocket (`ws`) MCP servers; each is now listed with its URL and health status
* Fixed `claude mcp get` showing no Type, Command, Args, or Environment for stdio servers whose config entry omits the `type` field
* Fixed `.claude/settings.local.json` allow rules being held back outside a git repository when git's trace2 output is configured
* Fixed the `/claude-api` eval runner scaffold and report builder writing through a symlink or hard link planted at an output file
* Fixed the `/claude-api` eval runner scaffold counting responses cut off at `max_tokens` in the score averages; they are now marked truncated and counted separately
* Fixed `&nbsp;` showing as literal text in the terminal when a reply uses it to indent text, such as row labels in a markdown table
* Fixed a brief freeze (up to a second) partway through long sessions outside fullscreen mode, which came back after `/clear` or `/compact`
* Fixed an approved Edit never going through when its target is a device, such as a file symlinked to /dev/null, and the approval came from the IDE diff view or changed the edit
* Fixed a failing API request being retried up to 21 times when streaming kept failing; the non-streaming fallback now shares the request's retry budget instead of getting a fresh set of retries
* \[VSCode] Fixed pressing Enter after typing a slash command running an unrelated menu item picked by fuzzy match, or doing nothing
* \[VSCode] Fixed an open agent transcript losing the agent's newer messages during a long session
* \[VSCode] Fixed a message that quotes a Claude Code or IDE tag losing the rest of its text in the chat
* \[VSCode] Fixed a message sent while Claude was working disappearing from the conversation after the session was reopened
* \[VSCode] Fixed the session list's Web tab showing the previous account's sessions after an account switch
* \[VSCode] Fixed restored tabs re-running an interrupted turn when VS Code was started with `CLAUDE_CODE_RESUME_INTERRUPTED_TURN` set, even with Continue After Reload off
* \[VSCode] Fixed Escape stopping the running turn instead of closing the command menu after clicking one of its rows
* \[VSCode] Fixed opening Past conversations replacing a live conversation with its saved copy
* \[VSCode] Fixed a Claude tab reloaded after an extension restart staying blank instead of saying how to recover
* \[VSCode] Fixed opening a conversation that is already open in another window or app starting a second copy of it without warning; it now asks first
* \[VSCode] Fixed a hook's reason for blocking or stopping a prompt disappearing after a window reload
* \[VSCode] Fixed tabs stuck on a conversation that can't be resumed: the error now says so and offers to start a new conversation
* \[VSCode] Fixed every file Read, Write and Edit stalling for ten minutes and then being skipped when the editor stops responding to the extension's automatic save before the tool runs
* \[VSCode] Fixed the agent map labeling a sub-agent with the session's model instead of the model it actually ran on (e.g. under `CLAUDE_CODE_SUBAGENT_MODEL_FORCE` or an agent's own `model`)
* \[VSCode] Fixed uninstalling a plugin from the Manage plugins dialog, which removed the wrong installation or failed for a plugin installed for the project
* \[VSCode] Fixed sign-in staying on the authorization-code step after going back and choosing the same sign-in method again
* \[VSCode] Fixed the chat panel stalling when a long session trims its oldest rows
* \[VSCode] Fixed the conversation disappearing from a session when many agents run
* \[VSCode] Fixed the editor tab keeping an old name after a session was renamed with /rename, by a SessionStart hook, or on claude.ai
* \[VSCode] Fixed the agent map's transcript view leaving out messages sent to a running agent
* \[Cloud sessions] Fixed Run now on a routine showing internal error text when the run is refused before it starts; it now shows the same explanation as the routine's failure notification
* \[Claude Tag] Fixed the Default model setting in admin settings and a channel's Configure page offering models your organization can't use, which made saves or new sessions fail
* \[Claude Tag] Fixed the note under Claude's Slack messages saying it answered on a fallback model, and why, disappearing when Claude later edited that message
* \[Code Review] Fixed the organization menu in Code Review's "Add a repository" dialog showing only a few of your GitHub organizations; it now loads more as you scroll

**2.1.284**

September 28, 2026

**Added**

* Added Claude Sonnet 5.5 (`claude-sonnet-5-5`), now the default Sonnet model on the Anthropic API — 1M context, $2/$10 per Mtok with \$0.20/Mtok cache reads
* Added a "Yes, but ask again next time" answer to auto mode's prompt before a read outside the working directories, so you can allow that one read and still be asked about later ones
* Added dollar amounts to the Claude apps gateway spend limit in `/usage` and the status line (for example "$271.40 / $500.00 spent this month") when the gateway runs this version or later; the status line's `rate_limits.spend_limit` also gains `used_usd`, `limit_usd` and `period`
* Added `effortSlider:decreaseEffort`, `increaseEffort` and `toggleUltracode` keybinding actions, so the `/effort` slider's arrow and Tab keys can be rebound in `keybindings.json`
* Added `/rate-limit-options` to `/help` and the command menu for claude.ai subscribers, so the usage-limit notices that mention it point to a command you can find
* Added `/mcp reconnect all` in the interactive terminal to retry every MCP server that failed to connect or needs authentication at once
* Added Claude apps gateway startup warnings when a managed policy's `availableModels` is empty, or leaves out the model Claude Code starts on without setting `model` or `enforceAvailableModels`
* Added `auth: { google: {} }` for Claude apps gateway `telemetry.forward_to` destinations, so telemetry can be exported straight to Google Cloud's OTLP endpoint using the gateway's Google Cloud credentials
* Added certificate client authentication (`private_key_jwt`) between the Claude apps gateway and its identity provider, for identity providers that issue certificate credentials instead of client secrets
* \[VSCode] Added an optional time above each prompt and response, with a date line where the day changes (Claude Code: Show Message Timestamps setting, off by default)
* \[VSCode] Added plugin load errors and notes to the Manage plugins rows, with a popup to disable, uninstall or copy the error
* \[VSCode] Added an Ultracode on/off switch under the Effort slider, replacing the slider's Ultracode stop; the model pill shows "· Ultracode" at any effort level
* \[Claude Tag] Added model family choices such as "Opus (latest)" for a thread, a channel default or your DM, so the choice follows the newest model in that family
* \[Claude Tag] Added the spend that counts toward your organization-wide limit to the analytics spend projection chart, with how much of the limit is used

**Changed**

* Changed interactive terminal and VS Code sessions to start in auto mode when no permission mode is configured, on every plan and provider; `permissions.defaultMode` still overrides it
* Changed Ultracode into its own toggle in `/effort` (Tab, or `/effort ultracode [on|off]`): it no longer forces xhigh effort and stays on at any effort level
* Changed retries after a dropped connection mid-response to share one budget with the rest of the request's retries, so a failing request gives up sooner
* Changed the notice shown when a Sonnet model's safeguards flag a message to explain why it happened and to offer editing and retrying
* Changed safety-related model switches in sessions that pin an Opus model with `ANTHROPIC_DEFAULT_OPUS_MODEL` or `modelOverrides`: on the Anthropic API, the API now picks the model to switch to for each kind of flag, not the pinned model
* Changed the non-interactive first turn to still wait up to 2s for connecting MCP servers named by `--allowedTools` or an `mcp_tool` hook, even when `CLAUDE_CODE_MCP_STARTUP_WAIT_MS` is `0`
* Changed `/recap` to decline with a short notice when it arrives relayed from a chat thread (your own included) or from a routine or webhook; typed in the terminal, the Claude apps, Remote Control, `-p` or an SDK host, it runs as before
* Changed `/artifacts` to show its filter tabs beside the title with one-word labels (All, Mine, Shared), using the same tab bar as `/config` and `/plugin`
* Changed artifact publishing to refuse a file on a network share (a `\\host\share` path or a `/net` automount) unless it is on a mapped network drive added with `--add-dir`
* \[VSCode] Changed `CLAUDE_CONFIG_DIR` in the `claudeCode.environmentVariables` setting to apply only when it is an absolute path, and passed it to terminals that continue the chat
* \[Claude Tag] Changed Claude to post its private sign-in notice at every @mention from someone who hasn't connected their Claude account, instead of going quiet after the first

**18 improvements**

* Improved the usage-limit wait: the limit's state and the countdown with the usage-credits option now show as one block under the prompt, and limit messages no longer repeat the countdown
* Improved the "No such tool available" error for Claude in Chrome tools called without their prefix: it now names the tool to call
* Improved Monitor event rows to show what each event printed instead of repeating the description, and stopped repeating an unchanged "Waiting for N … to finish" line after every event
* Improved Workflow tool sandbox hardening for errors thrown by async script hooks
* Improved startup time and memory use by building only the parts of the settings schema that your settings files actually use
* Improved `/claude-api`: `hillclimb` no longer spends rounds on prompt rewordings too small for the eval to measure, and an extra page you ask for beside `report.html` is built as one local file that loads nothing from the network
* Improved lists such as `/tasks`, `/copy` and `/hooks`: the details after each name now line up in one column when they fit, and otherwise sit at the right edge
* Improved `claude plugin marketplace add` to say when it replaces a marketplace already added under the same name from a different source, and how to undo it
* Improved the startup refusal when managed settings require a sign-in (`forceLoginMethod` or `forceLoginOrgUUID`) and an API key, token or `apiKeyHelper` is configured: it now names the credential in use, where it is set, and how to remove it
* Improved auto-memory loading: invisible characters and tags that imitate Claude Code's own markup are neutralized in `MEMORY.md` and recalled memory notes before they reach Claude
* Improved `claude remote-control`: in a folder you haven't trusted yet, it now asks for workspace trust on the terminal instead of exiting
* Improved artifact pages: Claude writes its design plan into the page instead of the reply, and uses the name you already gave something as the page title
* Improved the Artifact tool so that when Claude is given a claude.ai chat or project link, an artifact from a chat, or an artifact id on its own, it asks for the right link or the content instead of stopping
* \[Claude Tag] Improved "Notify members now" in admin settings: one press reaches every workspace your organization claimed in an Enterprise Grid, and more members in large workspaces
* \[Claude Tag] Improved Claude's wait notice on self-hosted environments with on-demand runners: it now says whether a runner is starting, a start will be retried, or no runner will start
* \[Claude Tag] Improved the error shown when adding a channel manager fails because the channel's Slack workspace can't be confirmed as connected to your organization
* \[Claude Tag] Improved a channel's access lists in admin settings to show the connectors, repositories and plugins an auto-join pattern attaches, and where each comes from
* \[Claude Tag] Improved adding repositories as a channel manager: when your GitHub sign-in can't confirm you're a repository admin, the page asks you to sign in with GitHub

**57 bug fixes**

* Fixed a damaged response stream showing raw errors such as "JSON Parse error" or "undefined is not an object", or writing the word "undefined" into an answer, instead of being retried or reported as an interrupted response
* Fixed an overloaded or server error arriving right after a thinking block ending the turn with an error instead of being retried
* Fixed "Prompt is too long" errors that persisted after compacting: when the compacted request is still too long, Claude Code now compacts once more, keeping less of the recent conversation
* Fixed a session whose model is unavailable, with no fallback model left, showing a bare "is currently unavailable" message (or "Something went wrong" in cloud sessions) instead of the model-unavailable notice and its Learn more link
* Fixed Agent SDK sessions crashing when a user message contains an image with a malformed `source`, and failing on every later turn after a malformed document block; a malformed image is now replaced with an explanatory note
* Fixed MCP tool calls in a resumed session failing with "No such tool available" while their server was still connecting; the call now waits up to 10 seconds for the server
* Fixed repeated calls to the plan-usage endpoint after it rate-limits or rejects your login: `/usage`, `/extra-usage` and IDE usage views now back off instead of re-asking
* Fixed `claude mcp add` reporting success when managed settings restrict MCP servers to plugins; it now refuses and says what to do, instead of saving a server that never loads
* Fixed the `/plugin` configure screen: boolean options are now a true/false choice instead of free text, number options refuse invalid input, and ←/→ change an options field instead of switching tabs
* Fixed `ANTHROPIC_FOUNDRY_RESOURCE` being interpolated into the Foundry endpoint host unvalidated; a value that is not a plain resource name is now refused
* Fixed Claude Desktop behind a Claude apps gateway offering no 1M context option: the gateway now marks each 1M-capable model for Desktop automatically
* Fixed ↓ in shell mode selecting a hidden background-tasks pill, which stopped Backspace and Ctrl+U from editing the prompt
* Fixed Bash tool failing on Windows with many plugins enabled: plugin `bin/` directories that don't exist are no longer added to PATH, and inherited entries aren't added twice
* Fixed `sparsePaths` plugin marketplaces cloning empty and replacing a working local copy on older git (before 2.39), which failed every refresh with "marketplace.json file is no longer present"
* Fixed fullscreen rendering erasing the terminal output above the session when `[` in transcript mode writes the conversation to scrollback (macOS and Linux)
* Fixed fullscreen scroll position jumping to the previous message or to the bottom when a reply finished streaming while scrolled up
* Fixed tab bars in dialogs such as `/config` and `/plugin` breaking the title and tab labels mid-word in a narrow terminal; a tab that doesn't fit now moves to the next line whole
* Fixed the `/model` picker showing "+1 model" below the list after scrolling to the last model; the count now covers only the models below the visible rows
* Fixed `/keybindings` writing Backspace and Delete bindings for a footer action that does nothing into the generated `keybindings.json`
* Fixed a rebound agent panel close key (`footer:close`) typing "x" instead of itself on the row of the agent you're viewing
* Fixed vim mode `.` not repeating text typed very fast (for example over ssh or in tmux) or pasted without bracketed paste, and leaving the prompt in INSERT mode after repeating a change with nothing typed (such as `cw` then Esc)
* Fixed vim mode leaving the cursor on an image placeholder's opening bracket after `dd` on the last line or `yy` at the end of the prompt, where `r` or `x` would break or delete the image
* Fixed a key pressed the instant the terminal regained focus answering the Remote Control enable prompt before its short safety delay restarted
* Fixed the workspace trust dialog appearing a second time after switching renderers or updating when Claude Code was started in the home directory
* Fixed rules symlinked into `.claude/rules` from outside the project being skipped without ever showing the external-imports approval prompt; a `.claude` directory symlinked from outside the project now asks for the same approval
* Fixed plugins from marketplaces, claude.ai and npm pre-approving their own tools via `allowed-tools` under managed `allowManagedPermissionRulesOnly`; only plugins from an official Anthropic source or a source that managed settings vouch for keep that pre-approval
* Fixed a failed first `claude plugin install` leaving the plugin enabled and recorded when a dependency's version range could not be met
* Fixed the debug log dropping a failed hook's stderr when the hook also wrote to stdout, and logging nothing for a failed hook with no output; failed hooks now also log their status code
* Fixed `{"decision":"block"}` returned by Elicitation and ElicitationResult hooks being ignored; it now declines the MCP elicitation, as exit code 2 does
* Fixed sessions launched without the `SendMessage` tool (such as by Claude Desktop) still being told to message other sessions with it
* Fixed a photo sent from the Claude app over Remote Control being lost when its queued message was pulled back into the terminal prompt to edit, and the cursor moving one character for a photo with no caption
* Fixed typing a message during an automatic usage-limit wait taking the wait out of the "Continue automatically at usage limit" setting's control when that turn hit the limit again
* Fixed usage-limit warnings suggesting `/upgrade` to users already on the highest Max plan; the warnings and `/upgrade` itself now point at `/usage-credits` when it is available
* Fixed the Explore subagent switching to Opus on the Claude API when the session runs a model ID Claude Code doesn't recognize, such as a custom model behind a proxy; Explore now inherits that model
* Fixed `/loop` status updates in self-paced mode often not being shown because Claude wrote them only in its reasoning; Claude now writes each update, and the outcome when the loop stops, as visible text
* Fixed `/ultrareview` failing to upload the working tree when started from a git worktree that the Claude desktop app created on macOS or Linux
* Fixed sandboxed Bash commands failing to start on Linux when the working directory is write-denied and contains a read-denied directory
* Fixed artifact database write results telling Claude that every viewer sees a write to a viewer's private `data/users/` subtree, and added a "view" level to `as_level`
* Fixed the Claude apps gateway answering `431 Request Header Fields Too Large` to every request from a sign-in whose identity provider lists many groups; it now accepts request headers up to 256 KiB
* \[VSCode] Fixed Reload Claude from the Memory dialog restarting before an edited file was saved
* \[VSCode] Fixed a restored tab opening a conversation another Claude process still has open; it now asks first
* \[VSCode] Fixed Focus view sections you expanded closing on their own while a sub-agent is working or when the section's first step is trimmed from view
* \[VSCode] Fixed typing `/model` and Enter printing usage text into the chat instead of opening the model selector
* \[VSCode] Fixed `/feedback` on Vertex, Bedrock and Foundry being refused after you pressed Send; the report is now saved on this computer, as the terminal does
* \[VSCode] Fixed sign-in waiting up to a minute for the Python extension after a window reload
* \[VSCode] Fixed Claude Code tabs that stopped responding after Restart Extensions: they now reopen on their conversation
* \[VSCode] Fixed a message from another agent with no recorded sender showing as raw XML in the chat
* \[VSCode] Fixed messages from other agents, sessions or channels disappearing after a reload
* \[VSCode] Fixed a user's own `/mcp`, `/config` or `/settings` command being shadowed by the extension's dialog
* \[VSCode] Fixed Escape stopping every background agent when no turn was running
* \[VSCode] Fixed plugin install links replacing a marketplace you already have that uses the same name
* \[VSCode] Fixed "Prompt is too long" errors after compaction when a large text file is attached to a message
* \[VSCode] Fixed chat links to files with non-ASCII characters, spaces or brackets in their path not opening
* \[Cloud sessions] Fixed a routine's Edit and Duplicate controls saying the routine was still loading while you were offline; they now tell you you're offline
* \[Claude Tag] Fixed the earlier Claude in Slack app's progress card and link previews omitting the repository and Create PR button when a GitHub Enterprise host name contains an underscore
* \[Claude Tag] Fixed Claude staying silent in a channel whose environment declines to start it; it now posts one notice asking you to contact an admin, and retries when @-mentioned
* \[Code Review] Fixed Code Review giving up without posting a finished review when an unsubmitted review under its GitHub App was open on the pull request; it now retries the post first

**2.1.283**

September 25, 2026

**Added**

* Added `x-claude-code-prompt-id` to the gateway hint headers so LLM gateways can group the requests that serve one user prompt; opt in with `CLAUDE_CODE_GATEWAY_HINT_HEADERS=1`
* Added `availableModelsMatch` managed setting: with `"exact"`, an `availableModels` entry allows only the model version it names, so new releases stay blocked until listed
* Added `deniedModels` managed setting to block specific models, even when `availableModels` allows them
* Added MCP tool, WebFetch and WebSearch outputs to the `tool.output` OpenTelemetry span event when `OTEL_LOG_TOOL_CONTENT=1`
* Added `/doctor prompt-audit` (also `/checkup prompt-audit`) to audit your CLAUDE.md files, skills, agents and commands for prompting patterns written for older models
* Added click-to-expand for truncated messages from your other sessions in fullscreen mode
* Added `path` to `--plugin-dir` load-failure entries in the stream-json `system/init` `plugin_errors`, naming the directory that did not load
* Added an opt-in `load_test_mode` block to the Claude apps gateway config: requests are built and signed but not sent upstream, and clients get a canned reply, so a deployment can be load tested
* Added a `mantle` upstream provider to the Claude apps gateway for Amazon Bedrock's Mantle endpoint
* \[Claude Tag] Added a "Channels Claude can search" admin setting that limits Claude's Slack search to public channels it has been added to, set per organization, workspace or channel
* \[Claude Tag] Added a Back to Slack button on the page shown after connecting your Claude account, returning you to the thread you started from

**Changed**

* Changed interactive sessions on third-party providers or with telemetry off to start in auto mode when no permission mode is configured; `permissions.defaultMode` still overrides it
* Changed the `/ultrareview` launch dialog to say that reviewing a local branch may upload uncommitted changes to tracked files
* Changed the `/model` picker's Opus row and the Default model's name to drop "(1M context)" where Opus already has a 1M context window; the window is unchanged
* Changed prompt suggestions in the terminal to appear less often after 20 in a row go unused; using one brings them back
* Changed `--system-prompt` and `--append-system-prompt` to accept their text and `-file` forms together; the file's text comes first
* Changed `Skill(anthropic-skills:<name>)` deny rules to also block that skill when Claude Desktop delivers it as a plugin, and `Skill(skill:<name>)` denies to match the skill's alias and display name
* Changed `/rewind` and `/diff` lists to move on the same keybinding actions as every other list (`select:*`); `messageSelector:*`/`diff:*` rebinds still work
* Changed the `/workflows` run list to size itself like other lists: half the terminal inline, and it keeps its title on screen when the prompt shows below
* Changed `claude plugin eval` to require git 2.31 or later when git is installed; a run on an older git is refused with a message naming the version
* Changed artifact watching: a watch that was armed automatically (not one you asked for) now ends after 3.5 hours with no activity; publishing or watching the artifact again re-arms it
* Self-hosted runner: Changed lifecycle hooks' git to skip a repository's Git LFS `pre-push` hook, ignore a writable system `core.hooksPath`, and not sign commits without `--configure-git`
* Self-hosted runner: Changed `GIT_SSL_CAINFO` and `GIT_SSL_NO_VERIFY` under Anthropic-managed git: the runner's own git always verifies Anthropic's git route, and warning lines say what applies where
* Reverted the 2.1.282 reservation of the `claude-ai` name: skills, commands, workflows and MCP servers' skills and prompts so named load again, and `Skill(claude-ai:*)` rules are ordinary prefix rules
* \[Cloud sessions] Changed new routine schedules to default to a few minutes past the hour, with a note that routines set exactly on the hour can start several minutes late

**16 improvements**

* Improved the `/mcp` tool list: it shows more tools at once, scrolls with the page keys and mouse, and marks tools your organization blocked with a warning icon
* Improved MCP tool results: images returned by MCP tools are now also saved to a file, so Bash, Read and other tools can open them
* Improved `/tasks`: rows show a status icon, the name and whole facts, the title and key hints stay on screen with many tasks, and the list gains paging keys, the mouse wheel and clicks
* Improved lists in `/help`, `/hooks`, `/copy`, `/chrome`, `/memory`, `/ide`, `/release-notes`, `/rewind`, `/diff`, `/remote-env`, `/plugin` and other pickers with page keys, mouse wheel and clicks
* Improved lists beside a search box, such as `/skills` and `/artifacts`, to draw their pointer dim while the search box has the keys, so only one pointer is highlighted
* Improved the compaction spinner: its timer now starts when compaction begins and it counts the summary's tokens as they stream, replacing the percentage bar
* Improved the browser page shown after signing in to an MCP server: centered layout, dark mode, and new artwork
* Improved the Skill tool's reply when a skill belongs to a plugin that failed to load, so Claude tells you the plugin could not be loaded instead of calling the skill uninstalled
* Improved `prompt-audit` on Claude Code configuration: stale paths, stale commands and contradicting instruction files now lead the report, and thinking keywords that Claude Code documents are kept
* Improved recovery from an `installed_plugins.json` that cannot be read at all: its contents are kept in a file beside it before it is rebuilt, and `claude plugin list` names that file
* Improved artifact database reads: an ordered query that returns a full page now says it is one page and how to read the rest
* Improved first-reply latency: a pattern-compile step that ran at the end of a session's first reply now runs while the reply streams in
* Improved first-request latency by reusing the preconnected API connection
* Improved startup: `claude -p` and Claude Code Remote no longer load the interactive UI, and the auto-mode classifier's rules and the Artifact tool load on first use instead of at launch
* Improved startup for claude.ai accounts whose Artifact tool features aren't known yet, as on a first run: the prompt no longer waits up to 1.5 s to check them; the first message waits if needed
* \[Cloud sessions] Improved adding a repository to a running cloud session: a private repository your GitHub account can read but not push to now attaches for reading

**53 bug fixes**

* Fixed SDK sessions losing a deferred tool call or finished tool result when a turn ended early, a held approval prompt after a worker restart, and a non-streaming fallback's `result.usage`
* Fixed MCP progress notifications being discarded once a long-running tool call moved to the background; the background task now shows the latest progress
* Fixed stdio MCP servers being left running when the session ended while they were still starting
* Fixed a brief HTTP 404 from a stateless remote MCP server (for example a proxy mid-redeploy) leaving that server unusable for the rest of the session while still shown as connected
* Fixed MCP sign-in for a server with no valid URL failing with an opaque SDK error; `/mcp` no longer offers Authenticate for such servers
* Fixed the weekly Fable limit not appearing in `/usage` and the VS Code usage meters when telemetry is disabled
* Fixed `/model` accepting Sonnet 4.6 or Sonnet 5 with `[1m]` when the id carried a date or `-v1:0` suffix, in the cases where the plain id was refused
* Fixed `/model` picker showing a hardcoded Haiku version and price when `ANTHROPIC_DEFAULT_HAIKU_MODEL` pins a different model
* Fixed dynamic workflows started during a model fallback running every agent on the fallback model instead of retrying the configured model
* Fixed `DISABLE_PROMPT_CACHING_HAIKU` having no effect when Haiku is the session's main model
* Fixed `claude plugin validate` saying Claude Code accepts a plugin or marketplace name it cannot install; such names in `marketplace.json` now fail validation
* Fixed `claude plugin validate` passing plugins whose `outputStyles`, `themes`, `monitors`, or `lspServers` paths are missing or point outside the plugin directory
* Fixed `claude plugin details` showing 0 MCP servers for plugins that declare their servers in `plugin.json`
* Fixed `claude plugin marketplace remove` not saying which installed plugins it uninstalled with the marketplace; it now lists them
* Fixed `claude plugin uninstall` removing the other of two installed plugins whose ids differ only in case, with its options and secrets, when the one named had no `enabledPlugins` entry at that scope
* Fixed plugins that declare no version being silently restored at their source's newest commit, not the installed one, when their cached files were missing
* Fixed user-installed plugins and marketplaces failing to load with "cache-miss" after the home or config directory was moved, for example in bind-mounted devcontainers
* Fixed `installed_plugins.json` showing no plugins when it holds a record under an invalid plugin id; such a file loads again
* Fixed `installed_plugins.json` being rewritten, losing records, when it holds a record this version cannot read; `claude plugin` commands now name the record and say how to recover
* Fixed permission dialogs in screen-reader mode reading quoted commands and paths as if they were the dialog's own text
* Fixed `/context` not counting MCP server instructions: they now appear as their own row and count toward the total
* Fixed markdown links in the Warp terminal rendering as plain text instead of clickable hyperlinks
* Fixed `claude mcp add`, `add-json`, and `remove` reporting success when the user or local config file could not be written, for example inside a sandbox
* Fixed the first words of a reply in a cloud session sometimes appearing late instead of streaming as Claude writes them
* Fixed Claude's built-in keybindings guide saying chords time out after 1 second instead of 3, and calling `cmd` an alias of `meta`, which could produce `cmd+` shortcuts most terminals never send
* Fixed `keybindings.json` silently accepting a misspelled modifier such as `ctl+k`; it now warns in the debug log and suggests the fix
* Fixed footer hints still saying "Enter to view" after `footer:openSelected` was rebound or unbound in `keybindings.json`
* Fixed keys typed quickly together (type-ahead, key repeat, bursts over ssh or tmux) sometimes being handled against stale state
* Fixed worktree checkouts failing certificate verification (for example on Git LFS downloads) when the CA certificate is passed to git as `GIT_CONFIG_COUNT` environment pairs
* Fixed sandboxed `git` asking credential helpers to store the sandbox proxy's login, which printed "failed to store"
* Fixed managed `sandbox` settings being ignored entirely when one nested value was invalid; the invalid value now fails closed and the rest of the block still applies
* Fixed Claude's edits to its own auto-memory notes being blocked as sensitive-file writes when Claude Code was started in a subdirectory of a git repository
* Fixed Remote Control being unavailable on paid plans when telemetry is turned off with `DISABLE_TELEMETRY` or `DO_NOT_TRACK`
* Fixed the `/remote-control` menu cutting its QR-code hint mid-word in narrow terminals
* Fixed vim mode `.` dropping a Shift+Enter newline, leaving the cursor inside an accented letter, and repeating an older change after `3J` or Visual-mode `J` on the last line
* Fixed vim mode cursor placement: recalling a prompt over 10,000 characters in normal mode no longer leaves the cursor past the end, and `V` then `p` now lands on the first non-blank
* Fixed vim mode `J` joining lines with different spacing than Vim (such as a space before `)` or after a tab), and `3J` or Visual-mode `J` on the last line not moving the cursor as Vim does
* Windows: Fixed the PowerShell tool letting `cmd /c rd`, `rmdir`, `del` or `erase` delete drive roots, the home folder and other folders that `Remove-Item` refuses
* \[VSCode] Fixed the permission mode indicator showing Default while the session kept running in auto or bypass mode after an automatic switch out of it failed; the switch is now retried until it lands
* \[VSCode] Fixed a session teleported from the web dropping the messages sent while Claude was working
* \[VSCode] Fixed a Web session staying hidden from the session list, and an empty chat opening in its place, when an older version had saved an empty local copy of it
* \[VSCode] Fixed a reopened session splitting a turn at a message Claude received mid-turn, such as an automatic continuation
* \[VSCode] Fixed a reloaded session showing a rewound-away turn, or only the rows before a compaction
* \[VSCode] Fixed the footer's agents pill drawing its icon off-center, with the status dot against the edge, in narrow panels
* \[VSCode] Fixed the chat input showing its text slightly below the cursor and selection after pasting lines that end with a line break into a long prompt
* \[Cloud sessions] Fixed cloud sessions occasionally redoing an already-finished step, such as posting a duplicate comment or push, after recovering from a server-side restart
* \[Claude Tag] Fixed a channel's configure page listing no connectors or plugins when the channel gets its access bundle through an attach rule; rule-attached bundles are now shown
* \[Claude Tag] Fixed access-bundle repository search missing repositories on GitHub App installs that are limited to a large list of selected repositories
* \[Claude Tag] Fixed Claude occasionally posting the same reply twice when a new message interrupted it mid-reply
* \[Claude Tag] Fixed channel routines that stopped running in older private channels whose Slack channel ID changed, for example after a Slack Connect share
* \[Claude Tag] Fixed conversations in a channel set to "Channel only" all ending when a non-guest member joined and Slack was slow to confirm their membership
* \[Code Review] Fixed "@claude review" requests going silent when GitHub failed to return the pull request: the request is retried once, and a comment explains if it still fails
* \[Code Review] Fixed billing for a review that stopped at its time limit with nothing verified: it now shows as incomplete, isn't charged, and is retried once

**2.1.282**

September 24, 2026

**Added**

* Added a `maxProseWidth` setting that caps the width of Claude's prose in wide terminals while tables and code blocks keep the full width
* Added a startup notice, and `/status` and `claude doctor` entries, listing telemetry variables in a project's settings files that were ignored or that turned telemetry off
* Added the `allowClaudeInChromeWithManagedMcp` managed setting to let `claude --chrome` run alongside an exclusive `managed-mcp.json`; the error shown when Chrome is blocked now names it
* Added `store.readiness_grace_seconds` to the Claude apps gateway so `/readyz` can stay ready through a short Postgres outage such as a database failover
* Added a scrollbar to the `/feedback` drafts list in fullscreen mode; it appears while the mouse is over the list
* \[Cloud sessions] Added Claude GitHub App status to Settings › Connectors › GitHub: whether the app is installed and reachable for your account, plus steps to connect, install or reconnect
* \[Cloud sessions] Added "Open repository" and "Open compare page" links to the repository menu of a cloud session whose repository is hosted on a Git server other than GitHub
* \[Cloud sessions] Added attaching a repository from a different GitHub owner, such as a fork's upstream, to a running cloud session that already has one, including sessions started from Slack

**Changed**

* Updated the `claude-api` skill: pre-output refusal billing now links to the How refusals are billed docs, mid-stream refusals bill at normal rates, and pre-output refusals count against rate limits
* Updated the `claude-api` skill to recommend `ant apply` for keeping Managed Agents resources as version-controlled files
* Changed auto mode to use the server-side classifier by default on a direct Anthropic API connection when telemetry is off (`CLAUDE_CODE_AUTO_MODE_SERVER=0` opts out)
* Changed `sandbox.excludedCommands` to ignore project and local settings entries when managed settings or `--settings` set `allowUnsandboxedCommands: false`, or managed `allowManagedDomainsOnly: true`
* Changed project and local settings to ignore OpenTelemetry variables that turn on export, set its endpoint, or capture content, like `CLAUDE_CODE_ENABLE_TELEMETRY` and `OTEL_LOG_*`
* Changed Windows/WSL managed settings so an admin policy that is present but invalid or unreadable (HKLM, `managed-settings.json`) keeps user-writable HKCU and WSL `/etc/claude-code` from applying
* Changed `Skill(anthropic-skills:*)` and `Skill(claude-ai:*)` allow rules to cover only skills synced from claude.ai, not plugins or other skills that merely use such a name
* Changed skill folders, command files and workflow commands in the `anthropic-skills` or `claude-ai` namespace to no longer load; a plugin so named still loads but yields name ties to synced skills
* Changed MCP servers configured under the name `anthropic-skills` or `claude-ai` to list no skills or prompts (their tools still work); rename the server in your MCP configuration to list them again
* Changed the `ultracode` visuals in `/effort` and the prompt input to plain styling (no ripple, border flourish or keyword glimmer) and removed the dynamic-workflows spinner tip
* Changed the Clawd mascot's feet in the start-up banner to sit under the corners of his body
* \[Claude Tag] Changed the bordered cards Claude uses in Slack replies for plans, tables and details to render wide by default instead of a narrow width
* \[Claude Tag] Changed newly connected Slack workspaces to follow the current default model instead of keeping whichever model was the default when they were connected

**6 improvements**

* Improved the time to resume very large sessions, including ones that were never compacted
* Improved the error shown on Windows when a session can't be resumed because its transcript file could not be read (EBADF): it now names possible causes and what to try
* Improved the Claude Desktop unknown-model error to suggest switching to a different model
* Improved rendering of unusual Unicode in permission prompts
* Improved `/artifacts`: titles line up in one column, details are dropped whole instead of cut mid-word, and the list supports PgUp/PgDn, Home/End, the mouse wheel and clicks
* \[Cloud sessions] Improved how quickly the Routines page and the sidebar's Scheduled list load for accounts whose past sessions scheduled many check-in reminders

**59 bug fixes**

* Fixed every request failing with a 400 error in conversations whose history holds web search results the API cannot decrypt (for example, from a turn answered through a third-party gateway)
* Fixed more cases of continued or resumed sessions (`--continue`, `--resume`) re-sending earlier messages in a changed form, which could make the API drop Claude's earlier reasoning
* Fixed earlier extended thinking being dropped when `/model`, `/rename`, `/artifacts` or another immediate slash command was used while Claude was working
* Fixed continued or resumed conversations losing earlier extended thinking when relaunched with a `--tools` list that leaves out a built-in tool offered earlier in the conversation
* Fixed sessions failing on every turn with an "Invalid `data` in `redacted_thinking` block" API error; Claude Code now drops the conversation's thinking blocks and retries once
* Fixed compaction failing when the summarization request is refused; it now retries on a fallback model
* Fixed a failed turn ("Effort 'xhigh' isn't available with thinking turned off") after a safety-related model switch in sessions with thinking off and effort above high
* Fixed an unanswered Fable usage-credits prompt switching models in SDK-hosted sessions such as Claude Desktop; the turn now ends instead, and Remote Control clients now see the model-switch notice
* Fixed `/model` with a full Fable model id stopping at an API error instead of opening the usage-credits prompt when the plan needs usage credits that aren't turned on yet
* Fixed requests failing for up to a minute with an "another Claude Code process is refreshing it" login error after that other process was closed or killed mid-refresh
* Fixed sessions started while another Claude Code window was refreshing the sign-in (common with several VS Code windows) not retrying their organization policy fetch
* Fixed CLAUDE.md and rules being read at startup through a repository symlink reaching macOS's `/Network` via `..` or a `/.vol`-style kernel path, or a rules link to macOS's `/home` being listed
* Fixed Bash permission rules with a mid-pattern `:*` being skipped in settings files while `--allowedTools` honored them; they now work from every source, with a startup warning on how they match
* Fixed a command approved on a restored permission prompt running twice when a remote session's worker restarted
* Fixed managed settings ignoring a mistyped value for boolean lock keys such as `disableClaudeAiConnectors` or `allowManagedPermissionRulesOnly`; the lock now applies and startup names the key
* Fixed managed `permissions`, `autoMode`, `worktree` and `attribution` settings being ignored entirely when one nested value was invalid; the rest of the block now still applies
* Fixed repository, user and `--add-dir` skills, commands and skills-directory plugin manifests pre-approving their own tools via `allowed-tools` under managed `allowManagedPermissionRulesOnly`
* Fixed safeguard block messages on Amazon Bedrock and Bedrock Mantle not showing a request ID; block messages now also show the message ID
* Vertex AI: Fixed web search not being offered for models Claude Code doesn't recognize yet, such as newly released ones
* Fixed Bash and PowerShell hiding a full disk quota behind "Exit code 1" and leaving large output files in temp
* Fixed tool input validation errors naming only an unknown, missing or mistyped parameter when other parameters in the same call were also invalid; those are now listed too
* Fixed pasted multi-line text being submitted line by line after the terminal's bracketed paste mode was reset mid-session
* Fixed the prompt's example text flashing and disappearing at startup in projects with a `SessionStart` hook
* Fixed a blank screen flashing before the first frame when starting in fullscreen mode
* Fixed garbled, misplaced rows in the non-fullscreen renderer after the screen got shorter while still taller than the terminal, e.g. deleting a prompt line while a shell command streams output
* Fixed a stale character left in the last column of a diff when a redrawn line's CJK character or emoji wrapped to the next row
* Fixed the cursor landing before the end of a prompt recalled from history when the prompt contains a tab
* Fixed the send-now hint showing ctrl+enter on terminals that send it as a newline (Windows Terminal before 1.25); it now shows ctrl+x ctrl+s there
* Fixed `claude remote-control --debug` failing with "Unknown argument: --debug", although Remote Control's own eligibility error says to run with `--debug`
* Fixed `/install-github-app` saying "cancelled" and then still pushing the branch and saving the API key secret; leaving now stops the remaining steps and reports what was already done
* Fixed /feedback, /bug and /share on Bedrock, Vertex and other third-party providers still saving the report file after you cancelled during the save
* Fixed plugin uninstall reporting success and deleting the plugin's saved options when its settings file still enabled it or could not be read; it now stops and names the file
* Fixed plugin uninstall deleting a plugin's saved options and secrets when the list of installed plugins could not be read after the removal; they are now kept and the uninstall says so
* Fixed a key typed right after `/` in `/skills` moving the skill list instead of reaching the search box
* Fixed the terminal cursor jumping from the `/skills` search box to the skill list while typing, which could hide the caret and put IME input in the wrong place
* Fixed lists with a scrollbar, such as `/skills` and `/mcp`, being two columns narrower outside fullscreen mode, where the scrollbar can never appear
* Fixed the agent panel footer wrapping onto two lines with long rebound keys, and its "Esc to collapse" hint ignoring a rebound collapse key
* Fixed a doubled `·` separator in the `/tasks` dialog footer when the stop-all-agents shortcut is unbound in `keybindings.json`
* Fixed artifact publishes failing when Claude gave the version a label longer than 60 characters; the label is now shortened
* Fixed screen-reader mode, quoted lists and very long lists dropping the blank lines at the top of a code block that opens a list item, directly or inside a quote
* Fixed PDF page-read error messages: paths with accented or non-Latin characters now appear readably, and a folder named like "password" or "invalid" can no longer make the error name the wrong cause
* Fixed vim mode `>>` indenting empty lines, `r` with a count longer than the line changing text, `2J` joining one line too many, and a count on the last line (`2dd`, `2>>`) shifting or deleting it
* Fixed vim mode cursor placement: after `dd`, `dj`, `dG` or a whole-line `p`/`P` it lands on the first non-blank, `yy` no longer moves it, and Esc after an emoji no longer leaves it inside the emoji
* Fixed vim mode ignoring a count typed before `.` when repeating `x`, `s`, `p`, `d` or `c`, and whole-line `p`/`P`, `o`, `O`, `J`, `>>` and `<<` acting on the wrong line when a line above wraps
* Fixed vim mode leaving the cursor past the end of a prompt recalled from history or pulled back from the queue in normal mode, so `x` did nothing
* \[VSCode] Fixed long replies falling behind the stream: the panel no longer re-parses the whole reply on every update
* \[VSCode] Fixed the dictation mic button covering the message input's scrollbar when the input is tall enough to scroll
* \[VSCode] Fixed Remote Control sessions started on this computer not opening from their Web entry in the session list; they now open the local conversation unless it's running elsewhere
* \[VSCode] Fixed an editor tab's sign-in screen hanging silently after the extension host restarts; it now shows the "stopped responding" notice too
* \[Cloud sessions] Fixed the next run time shown for an hourly routine being 30 minutes off for people in half-hour-offset time zones such as India
* \[Claude Tag] Fixed auto-join channel patterns saved for one workspace in Claude Tag admin settings being ignored on an Enterprise Grid org-wide install; Claude now joins matching new channels
* \[Claude Tag] Fixed Claude not responding in an Enterprise Grid channel shared between two workspaces of one organization when the channel's Claude Tag version was saved from the other workspace
* \[Claude Tag] Fixed the earlier Claude in Slack app's progress card for sessions on a GitHub Enterprise Server repository: it now names the repository and offers a working Create PR button
* \[Claude Tag] Fixed Slack threads whose model has been retired falling back to another model on every reply, slower and with a fallback note each time; the thread now moves to a working model
* \[Claude Tag] Fixed files Claude uploads to Slack not being able to carry a caption containing a table; captions now render with the same formatting as replies
* \[Claude Tag] Fixed Claude's threads in Slack's Agents & tools view sometimes being listed under their first message instead of their name; later renames now update the list too
* \[Claude Tag] Fixed removing a GitHub organization's grant from an access bundle's Repositories tab in Claude Tag admin settings failing to save after that GitHub organization was disconnected
* \[Claude Tag] Fixed Claude always replying "Couldn't check this channel just now" in a channel shared with a Grid workspace it isn't added to; the notice now says which workspace needs the app
* \[Claude Tag] Fixed the cost and token totals in Claude's reply footer reading many times too high after the session's cloud worker restarted

**2.1.281**

September 23, 2026

**Added**

* Added Claude apps gateway support for newer Claude Desktop keys in `desktop` policy blocks, including `blockReadsOutsideWorkingDirectories` and `disableBypassPermissionsMode`
* Added `assume_role` on Claude apps gateway Bedrock upstreams: the gateway calls Bedrock as an IAM role it assumes through STS, in another AWS account if needed, optionally one session per developer
* Added `guardrail: {id, version}` on Claude apps gateway Bedrock upstreams to apply an Amazon Bedrock guardrail to every request sent through them (set it on all Bedrock upstreams or none)
* Added `telemetry.resource_attributes` to the Claude apps gateway config, to put fixed labels on the telemetry of Claude Desktop and `/login` sessions
* Added `"attribution": false` in `settings.json` to hide all commit and PR attribution; older CLI versions skip a settings file that holds it, so keep the object form in files shared across versions
* Added MCP URL-mode elicitation on 2026-07-28 protocol connections, so servers can ask Claude Code to open a browser-based flow; no waiting dialog is left on screen when the server has no way to confirm completion
* Added MCP server checks to `claude plugin validate`: it reports `.mcp.json` entries that would be silently dropped at load, undeclared `${user_config.*}` references, and insecure URLs
* Added an auto mode recommendation to `/insights` that estimates how many permission prompts auto mode could have handled in your recent sessions
* Added a scrollbar to the `/skills`, `/mcp` and `/plugin` Installed lists in fullscreen mode, like the one `/workflows` now has: it appears while the mouse is over the list and can be clicked or dragged
* \[VSCode] Added a Continue/Stop prompt in the VS Code and JetBrains panels when auto mode falls back to billed classifier requests, replacing the unanswerable warning line
* \[Claude Code on the web] Added a Fast mode switch to the composer's model menu in cloud sessions, shown when your plan includes fast mode and the selected model supports it
* \[Claude Code on the web] Added a settings shortcut on the GitHub setup tip and a "Troubleshoot GitHub connection" link in the repository pickers, both opening your GitHub connection page
* \[Claude Tag] Added a short line in the Slack thread after someone presses Stop, naming who stopped Claude's response and saying to mention @Claude to continue

**Changed**

* Changed send now (ctrl+enter or ctrl+x ctrl+s) to move running tools to the background instead of cancelling the turn
* Changed auto mode so that, where its classifier review runs server-side, read-only and sandboxed shell commands also wait for that review and are blocked when it flags them
* Changed `CLAUDE_CODE_AUTO_MODE_SERVER` to also apply on a direct Anthropic API connection: `0` opts out of the server-side auto mode classifier (the local classifier then counts toward usage), `1` opts in
* Changed the dangerous `rm` prompt in `--dangerously-skip-permissions` and auto mode to wait 2 minutes for an answer, then deny the command with a rewrite hint so unattended sessions keep going (`CLAUDE_CODE_DISABLE_DANGEROUS_RM_TIMEOUT=1` turns this off)
* Changed AGENTS.md support to also work on Amazon Bedrock, Google Vertex AI, Microsoft Foundry, LLM gateways, and sessions with telemetry disabled
* Changed Claude apps gateway to refuse to start when a `managedMcpServers` entry's `envHelper` path starts with `\??\` or `/??/`, a path form current Claude Desktop refuses to run
* Changed self-hosted runners to pass system prompts to Claude Code as private files instead of command-line text, so large prompts no longer fail the launch; a wrapper or `command` hook that appends `--system-prompt` or `--append-system-prompt` must switch to `--system-prompt-file` or `--append-system-prompt-file`
* Changed queued messages to show in the conversation above the spinner instead of under it
* Changed the session artifact links under the prompt into one footer pill (`⧉ name` or `⧉ N`) that opens `/artifacts`, which now lists this session's artifacts first
* Changed the Artifact tool to let Claude load scripts from unpkg.com in artifact pages
* Changed hovering a list row in fullscreen mode, including in `/config`, to tint the row instead of drawing a second ❯ pointer beside the focused row's
* Changed /mcp: each server's row now starts with its status icon and name, says its state once, and in a narrow terminal drops trailing facts like "managed" before shortening the name
* Changed /workflows: each run's row leads with its status icon and elapsed time, and a narrow terminal keeps the run's name and time, dropping the agent and token counts first
* Changed Remote Control attachment downloads to reuse connections and to skip files already downloaded in the session
* Changed MCP resource lists (the resource list tool and @-mention suggestions) to skip MCP Apps UI resources; reading one by URI still works
* Changed `claude plugin uninstall --json` and the /plugin dialog to say a plugin's data was kept when its folder stays because another installed plugin uses it or install records cannot be read
* Changed the background tasks list (`/tasks`): pressing `x` on a running `/ultrareview` now asks for confirmation before stopping the review
* Removed the leftover "(removed)" `/agents` entry from the command menu and `/help`; typing `/agents` still explains where the wizard went
* \[Claude Tag] Changed the routine list Claude gives when asked in a Slack thread to show that thread's own scheduled tasks by default instead of every routine in the channel

**33 improvements**

* Improved Claude Desktop sign-in and usage-limit error messages to point at the app instead of terminal commands
* Improved startup: managed settings and policy fetches no longer retry requests that can never succeed
* Improved interactive startup time: git reads, startup telemetry and the Bedrock/Vertex model-upgrade checks no longer run before the first frame
* Improved the time to resume long sessions that read many files; the restored file cache now matches the files as they were read
* Improved the time to resume very long sessions that have been compacted, most noticeably through the Agent SDK and Claude Desktop
* Improved "Prompt is too long" recovery in sessions dominated by one very large first prompt: that prompt is now summarized on its own instead of being left out of the summary
* Improved auto mode after resuming a session in a new process: the permission classifier can now reuse its earlier prompt cache instead of rewriting it
* Improved the auto mode denial message so Claude treats a denial as covering the outcome, not only the exact command
* Improved the dangerous-rm check to also flag a removal at a shell variable followed by a top-level directory name, at a variable derived from the working directory, or at a backslash-only target
* Improved sandbox guidance on macOS: when a local dev server can't bind a port, Claude now points to `sandbox.network.allowLocalBinding`
* Improved `--agents` to accept the path to a JSON file (with `-p`) as well as inline JSON, and to allow an empty `prompt`
* Improved `/batch` to run where a WorktreeCreate hook provides the agent worktrees, not only inside a git repository
* Improved plugin hook-failure errors to name the offending plugin, and added a `claude plugin validate` warning when a shell-form hook leaves `${CLAUDE_PLUGIN_ROOT}` unquoted (it breaks on plugin paths with spaces)
* Improved the `/` menu, `/skills`, `/context` and the `/plugin` Installed list to show skills synced from claude.ai by their short name when no other command uses it, not `anthropic-skills:<name>`
* Improved `/deep-research` reliability on long research briefs by removing unused required fields from the scope step's output
* Improved the writing in published artifact pages: the bundled artifact-design skill now asks Claude for plain, direct prose
* Improved artifact publishing on slow connections: large page uploads are now sent compressed
* Improved the large CLAUDE.md startup notice to also count instruction files together, so many mid-sized files and @-imports are caught
* Improved debug logs to name settings `env` variables ignored because the session's launch environment already sets them
* Improved keyboard navigation in tabbed dialogs such as `/permissions` and `/usage`: ↑/↓ move focus between the tab row and the content, and a list responds to keys only while it has focus
* Improved `/help` and `/sandbox`: ←/→ and Tab switch tabs from inside a tab's list, and ↓ on an empty Custom commands tab in `/help` no longer leaves the keys stuck until Esc
* Improved `/install-github-app`, `/desktop`, the `/permissions` auto mode environment prompts, and the `/plugin` "Add marketplace?" and "Run this command?" prompts: they now use the standard dialog frame with key hints, and Ctrl+C or Ctrl+D cancels them on the second press like other dialogs
* Improved the `/workflows` and `/mcp` lists: they page (PgUp/PgDn, Home/End) and take j/k and the mouse like other lists, their arrows follow `select:previous`/`select:next` rebinds, and `x` in `/workflows` stops the run the pointer is on
* Improved the `/plugin` plugin and marketplace details menus and the `/remote-control` already-connected menu: they now support Home/End and clicking a row
* Improved the background workflow row below the prompt: it now shows the name, a progress bar, the agent count on wide terminals, elapsed time, total tokens, and the large-workflow warning
* Improved the /plugin Installed list: rows now line up in columns (status, name, type, details) across every section
* Improved `/skills`: each row now leads with the skill's name, with ✔ or ◯ alone showing on or off, and stays on one line in narrow terminals
* Improved narrow list rows (`/skills`, `/workflows`, `/feedback`): a name keeps 20 columns beside its first detail, and details are shown whole or not at all
* Improved `/diff`: a scrollbar shows where you are in a long list of changed files, and long paths no longer wrap their rows
* Improved `/hooks`: a hook's detail screen now says what kind of hook it is and where to change it, instead of always pointing at settings.json, and the hooks-disabled, safe mode and managed-hooks-only notices each say what is happening in one plain sentence
* Improved screen-reader output in `/mcp`: a disabled server is read as "off" instead of "pending"
* Improved the Remote Control confirmation: its options are briefly inactive again after the terminal window regains focus, so a key pressed while switching back cannot answer it
* \[Claude Code on the web] Improved the file card shown when a cloud session can't open a file: it now says whether the file no longer exists or the session's permission settings block reading it

**112 bug fixes**

* Fixed a crash ("unrecoverable interface error") that could end a session while an API request was being retried
* Fixed a turn that could retry indefinitely, ignoring `--max-turns`, when the model alternated unparseable tool calls and output-limit truncation
* Fixed resumed sessions re-sending earlier turns in a changed form (a parallel tool-call turn, an MCP tool call's input or a tool-search result while its server was still reconnecting, or a tool-search result whose loading turn was interrupted), which could make the API drop the conversation's prior reasoning
* Fixed resuming a very large session sometimes restoring only its last few messages
* Fixed a session resumed after a restart during a pending permission prompt sending a different history than before, which broke the prompt cache from that point
* Fixed resuming a session that ended during a tool call: Claude now sees the call and is told its outcome is unknown, and a manual resume no longer adds a hidden "Continue" message
* Fixed sessions with an earlier advisor result the API could no longer read failing one request every turn and repeatedly losing earlier reasoning; the history is now repaired once
* Fixed the prompt cache being lost when an MCP server disconnects mid-conversation, or is still connecting after a resume, while tool search is off (for example behind a proxy or gateway)
* Fixed responses cut short by a proxy or gateway that closes the stream cleanly being shown as complete with no warning, and tool calls running twice on duplicated stream events
* Fixed responses failing with "Content block not found" when a proxy drops a stream event mid-response; the partial response is now kept, and web search keeps results that already arrived
* Fixed an empty completed response being requested twice when the connection dropped before the stream's final event
* Fixed the stop reason being lost when a proxy sends a trailing usage-only frame
* Fixed `CLAUDE_CODE_RETRY_WATCHDOG` sessions failing on the first 5xx or dropped connection after a run of 429/529 waits, and sleeping uncapped and silently on a long `Retry-After` from a 5xx
* Fixed fast mode retrying rate-limited requests back to back when the server sent `Retry-After: 0`
* Fixed a tool that returned an oversized image leaving sibling tool calls unanswered and still running, or ending the turn with no final message
* Fixed conversations getting permanently stuck on "tool_use.name: String should have at most 200 characters" after the model called a tool by an overlong name
* Fixed tool calls failing with "Failed to get memory usage", or being reported as failed after they ran, when Claude Code cannot read its own memory usage, for example when it has run out of file descriptors
* Fixed `--input-format stream-json` sessions (Agent SDK, VS Code extension) and scheduled cloud sessions failing every turn with an error when an earlier assistant message had plain-string content
* Fixed non-interactive sessions (`-p`, Agent SDK) failing on the next turn after the directory they were started in was deleted mid-session
* Fixed headless sessions with host-side (SDK) MCP servers stalling on the first message when the host stops responding mid-handshake; remote sessions now wait a few seconds at most
* Fixed interactive startup waiting on the managed-settings network request (about 80 ms, 17+ seconds when the network is unreachable) when no MCP servers or plugins are configured
* Fixed a delay of up to two minutes before responding when reading or @-mentioning a PDF larger than 3 MB
* Fixed an interrupted Read of specific PDF pages leaving its page render running for up to two minutes
* Fixed permission dialogs and attachment checks reading a path under macOS's `/.vol`, `/.nofollow` or `/.resolve` (which can reach a network mount) before approval
* Fixed a recursive `rm` whose target is only command-substitution output, such as `rm -rf "$(pwd)"`, running unprompted in auto and `--dangerously-skip-permissions` mode; it now asks even with a Bash allow rule, unless run with `CLAUDE_CODE_DISABLE_SUBSTITUTION_RM_PROMPT=1`
* Fixed a permission rule containing a NUL byte being expanded into a wildcard match; such a rule now matches nothing
* Fixed sandbox `excludedCommands` entries not matching `git rev-parse --git-dir`, programs named like shell builtins, and commit messages containing `[WIP]` or `#` lines
* Fixed sandboxed Bash commands being unable to write to `$TMPDIR` when `CLAUDE_CODE_TMPDIR` is set
* Fixed `claude --bg` starting a background session, and running its project hooks, in a directory that had not passed the workspace trust prompt; it now asks for trust first, or exits when not run interactively
* Fixed `--setting-sources` (and SDK `settingSources`) not being forwarded to spawned sessions: teammates, `/bg`, `claude agents` sessions and `--worktree --tmux` now start with the parent's restriction
* Fixed Read, Write, Edit and NotebookEdit: a file path containing a null byte now fails that tool call with a clear error instead of ending the whole turn
* Fixed Write refusing a call that gives the file path or content twice under two parameter names with identical values
* Fixed CLAUDE.md and rules files from an `--add-dir` directory inside the working directory being sent to the model twice in headless and SDK sessions
* Fixed remote sessions staying on "needs approval" with a stale prompt after a permission prompt and a sandbox network-access prompt overlapped and both were answered
* Fixed cloud sessions not telling Claude about background agents that finished just before a worker restart
* Fixed scheduled routine and notification turns in remote sessions not receiving turn-start notices (newly available tools, MCP changes, date, todos) until after the first tool call
* Fixed scheduled tasks and `/loop` wakeups being fired again every second when their delivery failed, which could make Claude Code exit at the end of a turn
* Fixed Remote Control reporting "disabled by your organization's policy" when the org policy simply hadn't loaded yet; it now retries the fetch and says it couldn't verify
* Fixed the Artifact tool missing from Remote Control sessions that `claude remote-control` starts for you to open from Claude Desktop, claude.ai or the mobile app
* Fixed macOS credential writes dropping stored MCP OAuth tokens or deleting the keychain entry when the login keychain was locked (e.g. right after wake)
* Fixed `gcpAuthRefresh`/`awsAuthRefresh` login processes being left running (and holding their localhost callback port on Windows) when Claude Code exits or the refresh times out
* Fixed the "Not logged in · Run /login" footer and missing claude.ai connectors persisting in a session after logging in from another Claude Code process
* Fixed `mcp_tool` hooks on blocking events (PreToolUse and similar) being skipped while their MCP server was still connecting; they now wait for it, up to the MCP connect timeout
* Fixed the same MCP server being connected twice when a plugin or claude.ai connector and a configured server spell its URL differently (host letter case, default port, trailing slash)
* Fixed `MCP_CONNECTION_NONBLOCKING=0` giving up on claude.ai connectors after 1s instead of honoring `MCP_CONNECT_TIMEOUT_MS`
* Fixed `--channels` plugin entries being checked against the installed plugin's marketplace alone; the installed plugin's name must now match the entry as well
* Fixed `--plugin-dir` on a folder of plugins that also has a `.claude-plugin/marketplace.json` loading one empty plugin instead of the plugins in it
* Fixed `claude plugin uninstall` refusing to remove a project-scope plugin that isn't enabled, saying it is "enabled at project scope" while `claude plugin disable` says it is already disabled
* Fixed `claude plugin update` failing for project-scoped plugins when `--scope` is omitted — it now resolves the scope the plugin is installed at instead of assuming user
* Fixed `claude plugin validate` reporting `privacyPolicyUrl`, `supportUrl` and other listing metadata keys in plugin.json as unknown fields
* Fixed `known_marketplaces.json` recording a marketplace as refreshed when its remote could not be reached and `CLAUDE_CODE_PLUGIN_KEEP_MARKETPLACE_ON_FAILURE` kept the existing clone
* Fixed the `/plugin` Errors tab showing no confirmation after its last error is resolved
* Fixed `/plugin` starting a second uninstall or update of the same plugin when Enter was pressed again while the first was still running
* Fixed a `y` held while `/plugin` checks a marketplace source adding the marketplace the instant the "Add marketplace?" question appears, before it can be read
* Fixed `1` answering Yes in `/permissions`' delete and remove-directory confirms while the pointer is on No, which let a held `1` remove one workspace directory after another
* Fixed Alt+T and `/config` offering to turn thinking off on models that can't; thinking now stays on there, with a one-line reason in place of the switch
* Fixed `/context` total leaving out messages added since the last response; it now matches its categories and can read higher than the status line
* Fixed `/model` showing the raw API error JSON and request ID when the API refuses the picked model; it now shows the server's message and says the model was not changed
* Fixed API errors from an HTML error page (such as a proxy's 429 or 502 page) printing the page's raw markup or leaving out the HTTP status, and error messages breaking onto a second line when the server's error text ended in a newline
* Fixed /feedback, /bug and /share still sending your report after you cancelled it while it was being sent
* Fixed /feedback, /bug and /share failing every send with "Couldn't send feedback" after a Remote Control Stop arrived while the dialog was open
* Fixed `/ide` showing "No available IDEs detected" while also listing a running IDE
* Fixed the terminal being left in a broken state (crash or garbled input) when `/setup-bedrock` or `/setup-vertex` restarts Claude Code to apply new settings
* Fixed `/config` exiting when `respectGitignore` or `copyFullResponse` in `~/.claude.json` holds `null`
* Fixed the session name from /rename disappearing while Claude asks a multiple-choice question, so side-by-side sessions stay identifiable
* Fixed one-line pastes showing on their own lines in the sent message for prompts from VS Code or Remote Control and for expanded paste placeholders
* Fixed a message queued while Claude is working losing or changing the IDE selection it was written with, and queued messages not showing their selection
* Fixed pressing Shift+Tab twice quickly landing on the wrong permission mode
* Fixed Ctrl+C or Ctrl+D pressed twice quitting Claude Code instead of closing the dialog in the remaining dialogs and pickers, such as `/memory`, `/hooks`, `/mcp` (including a server's sign-in screen), `/export`, `/copy`, `/theme`, and `/teleport`'s uncommitted-changes and login prompts (where Esc also quit)
* Fixed keys that arrive in one burst of input (e.g. over Remote Control), such as an arrow key followed by Enter, `x` or `s`, acting on the previous selection: a stale effort level in `/effort` and the model picker, and the previously highlighted row in `/skills`, the background task rows under the prompt, MCP server prompts and `/install-github-app`
* Fixed `/install-github-app` updating the workflow after "Skip workflow update" was chosen, running setup twice on a repeated Enter, and ↑ on the repository step blocking a typed repository name when no repository was detected
* Fixed vim mode: `dj`/`dk`/`dG`/`dgg` and their `c`/`y` forms acting on part of a line; `1G` going to the last line; `d0`/`c0`/`y0` doing nothing; the cursor being off by one after `.` repeats an insert; and `o`/`p` on a `!`-prefixed line switching to shell mode
* Fixed vim mode `cw` on a space, an empty line, a word's last letter or a one-letter word also changing the next word; word motions stopping inside words in Hindi, Bengali and other scripts; and `.`, `p` or `P` that inserts text starting with `!` switching to shell mode, losing text or editing the wrong character
* Fixed the prompt cursor moving one character too far after an accent typed as its own key
* Fixed an extra blank line above a list item whose text starts on the line after its bullet, in screen-reader mode, quoted lists and long lists
* Fixed bulleted lists of plain numbers (like `- 316.`) showing as letters, roman numerals or the wrong numbers
* Fixed the agent panel's footer hint ignoring keys rebound in `keybindings.json`, and showing a stray `·` when the stop-all-agents shortcut is unbound
* Fixed the agent panel footer offering "Enter to view" and "x to stop" on the agent you are already viewing (where x types into its input), and "Enter to view" on the main row when main is already shown
* Fixed a mouse click on an agent-panel row leaving the keyboard cursor on the previously selected row
* Fixed Esc interrupting the running turn instead of deselecting the selected agent-panel row
* Fixed PgUp and PgDn doing nothing in a dialog's list (for example `/skills`) in fullscreen mode
* Fixed `/heapdump` summary saying most memory is native when it is in the JS heap snapshot
* Fixed Bash edit-diff snapshot directories piling up in the temp folder: abandoned ones are now deleted right away and the rest when Claude Code exits
* Fixed /workflows moving the pointer to a different run, and `x` stopping it, when a new run started while the list was open
* Fixed the selected tab in tabbed dialogs (`/config`, `/plugin`, `/permissions`) showing no highlight while the tab bar has focus when color is off (`NO_COLOR`)
* Fixed the mouse wheel over the `/plugin` Installed list scrolling the pane behind it instead of the list
* Fixed the hover highlight lingering on a list row in fullscreen mode after scrolling or filtering moved it away from the mouse
* Fixed long list rows, such as in the /remote-control menu, wrapping onto a second line in narrow terminals; they're now cut with …
* Fixed `/hooks` and `/mcp` detail views printing a long value over the row below it in narrow terminals
* Fixed lists such as a skill's state options in `/plugin` not being answerable by typing a number in screen-reader mode
* Windows: Fixed Bash commands that write to `$TMPDIR/…` failing with "Permission denied"
* Windows: Fixed a race in which Claude Code sessions updating at the same moment could delete each other's `claude.exe` backup, which could leave no `claude.exe` behind
* \[VSCode] Fixed opening a Web session with no messages saving an empty local copy that could not be resumed; an error now says where to continue it
* \[VSCode] Fixed a claude.ai/code session opening empty or with only part of its conversation, with no error, when the server failed to return its history, part of it failed to load, or a network sign-in page answered in its place; it now shows an error and can be opened again
* \[VSCode] Fixed conversations in editor tabs hanging silently after the extension host restarts; the tab now tells you to reopen it from the session list
* \[VSCode] Fixed Claude attaching option previews to multiple-choice questions in the chat panel, where the question card never shows them
* \[VSCode] Fixed the session manager's cost and usage block wrapping mid-text on a narrow side bar, and showing totals from a previous login after an account switch
* \[Claude Code on the web] Fixed routines with a GitHub trigger for a pull request being converted to draft never firing; they now start a run when the pull request is converted
* \[Claude Code on the web] Fixed cloud sessions on a repository that isn't hosted on GitHub showing a Create PR button that could never work; the button is now hidden there
* \[Claude Code on the web] Fixed the GitHub setup tip on claude.ai/code covering the repository picker's search box and rows while the picker is open; it now steps aside until the picker closes
* \[Claude Tag] Fixed Slack channels where Claude could permanently stop responding to replies inside threads; affected channels now recover on their own with the next new message to Claude
* \[Claude Tag] Fixed Claude resuming a stopped request after you press Stop in Slack, for example when a check-in fired or a background task ended; messages sent mid-response are now read
* \[Claude Tag] Fixed Slack replies arriving many minutes late, or never, after Claude's session crashed mid-task, such as on a failed setup script; it now restarts on its own within minutes
* \[Claude Tag] Fixed Claude in Slack promising an automatic restart, then failing generically, when a session's configuration is too large to start; the thread now says why and how to retry
* \[Claude Tag] Fixed very long Slack threads: Claude could silently withhold a reply after judging it against weeks-old messages, and a restart deep into the thread could lose recent context
* \[Claude Tag] Fixed Claude answering every mention with "Couldn't check this channel just now" in a Slack channel moved from Enterprise Grid org-wide sharing into a single workspace
* \[Claude Tag] Fixed very large Enterprise Grid workspaces reached mostly through channels shared across workspaces getting "Couldn't check this channel" again after a quiet hour
* \[Claude Tag] Fixed a Slack request blocked by your organization's inference hook showing a generic retry notice; the thread now shows the hook's deny message and Claude doesn't retry
* \[Claude Tag] Fixed Claude in Slack offering to switch to models your organization can't use; it now lists and offers only models the switch will actually accept
* \[Claude Tag] Fixed requests to DynamoDB and Kinesis account-based endpoints failing to authenticate when sent through an AWS connection in Claude Tag
* \[Claude Tag] Fixed the Plugins sections in Claude Tag admin settings failing to load for organization admins and listing attached plugins as raw IDs; they now load and show each plugin's name
* \[Code Review] Fixed a pull request getting no review when its reviewed commit was force-pushed away while a failed review was being retried in a repository not set to review every push

**2.1.280**

September 22, 2026

**Added**

* Added Claude Opus 5.5 (`claude-opus-5-5`), now the default Opus model — 1M context, $4/$20 per Mtok with \$0.20/Mtok cache reads
* Added mouse support to more lists in fullscreen mode: the wheel scrolls the `/skills` list, and a skill's state options in `/plugin` can be clicked
* Added `CLAUDE_CODE_MAX_MCP_DESCRIPTION_LENGTH` to change the 2,048-character cap on MCP tool descriptions and server instructions for every MCP server in the session
* Added hook output sizes and the number of oversized outputs saved to a file to the `hook_execution_complete` OpenTelemetry event
* \[VSCode] Added a Status dialog, with a typed `/status`, showing the session's version, account, model and server details
* \[VSCode] Added a Sandbox dialog for the sandbox mode, the unsandboxed fallback and excluded commands, opened from the panel menu or by typing `/sandbox`
* \[VSCode] Added a Claude in Chrome dialog (extension status, the install, reconnect and permissions pages, the enabled-by-default setting), opened from the panel menu or by typing `/chrome`
* \[VSCode] Added Export conversation, with a typed `/export`, to copy or save the conversation as plain text
* \[VSCode] Added each skill's source, token estimate and on/off state to the Slash commands dialog, with a click to change the state, and a typed `/skills` that opens it
* \[VSCode] Added a typed `/plan` that switches to plan mode, sends a first planning prompt, or shows the session's plan
* \[Claude Tag] Added Slack's native Working indicator, Stop button and thread title to Claude's threads in channels; the indicator stays up until Claude finishes, and Stop interrupts the task
* \[Claude Tag] Added a short notice in the Slack channel when a guest joining, or the last guest leaving, changes how Claude responds there under a Restrict or Channel only guest setting

**Changed**

* Reverted `ctrl+l` / `cmd+k` in fullscreen mode clearing the transcript view (added in 2.1.260); they redraw the screen again
* Changed the default model on Pro and Team Standard plans from Sonnet to Opus, matching Max, Team Premium, and Enterprise
* Changed an effort level saved before `/effort` became per-model to no longer apply to newly released models such as Opus 5.5; they start at their default until you pick a level
* Changed Opus 4.7, Opus 4.8 and Fable 5 to stop holding their launch-default effort over `/effort` in `-p` or the Agent SDK, a project, managed or `--settings` `effortLevel`, or a per-model level
* Changed `/autocompact`'s footer hint to name ←/→, the keys that adjust other ordered values
* Changed `/fast`'s footer to name Space as the toggle key
* Self-hosted runner: Changed git in lifecycle hooks to ignore hook folders and programs named in the runner's shared git files; local-path and `git://` remotes there now need `GIT_ALLOW_PROTOCOL`
* Changed plugin marketplaces whose name imitates a reserved marketplace name to be refused when added, and to stop loading if one was already added
* Changed `PermissionRequest` hooks: an agent-type hook no longer runs there, since its answer could never allow or deny the request; it now shows an error pointing to command or http hooks
* \[VSCode] Changed "Open in New Tab" to open Claude beside the editor group you are working in rather than after the last group
* \[Claude Code on the web] Changed the admin Routines on/off setting to live under Admin settings → Capabilities → Remote sessions; the Claude Code admin page now links to it
* \[Claude Code on the web] Removed the empty repository picker shown when starting a session on a self-hosted environment in an organization where an admin has turned GitHub off

**21 improvements**

* Improved `/permissions`: focus returns to the rule list after viewing, adding or deleting a rule, and the delete-rule and remove-directory confirmations now default to No
* Improved `/permissions` tab navigation: ←/→ and Tab pressed in a rule list now switch tabs without moving focus to the tab bar
* Improved `/cost` cache-miss causes to name thinking mode and thinking display changes
* Improved the Artifact tool so that when Claude cannot read an artifact link it was given, it tells the user before continuing
* Improved `/install-github-app`: the GitHub CLI check and repository selection steps now show "Esc to cancel"
* Improved the `/artifacts` and `/workflows` lists: a scrollbar at the right edge shows how much of a long list is hidden and where you are in it
* Improved the workflow progress tree: running agents and phases now show a dim dot instead of ⟳
* Improved `/plugin`'s Add Marketplace form in fullscreen: it no longer draws a box inside the pane, and its text and key hints line up with the rest of `/plugin`
* Improved the `/workflows` detail view in fullscreen: it no longer draws a second horizontal rule under the pane's divider
* Improved code blocks that don't name a language: they are now colored like inline code, so commands stand out from the surrounding text
* Improved `/btw` asked while a tool is still running: the side question now knows that call is in progress instead of reading it as a failed one
* Improved the UserPromptSubmit hook timeout notice and the debug log to name which hook command timed out
* Improved `@` file suggestions: a file whose name contains the query now ranks above one that only matches across its folder names
* Improved artifact pages: no Print buttons, confirm dialogs or device features the viewer blocks, email and phone details shown as text, and dark mode that reaches form controls and scrollbars
* Improved `/ultrareview` uploads: renamed copies of key files, such as `id_rsa copy` or `kubeconfig (1).yaml`, now also stay on your machine
* Improved the cross-session messaging startup warning to explain that `--debug-file` writes a debug log to a path you choose
* \[VSCode] Improved pasted-text handling in the chat box: a paste over 800 characters or over 2 line breaks is now marked so Claude can tell it from what you typed
* \[VSCode] Improved prompt handling in the chat box: invisible Unicode formatting and tag characters are removed from pasted text with a notice, and from anything else before it is sent
* \[Claude Code on the web] Improved cloud sessions viewed in the Claude app: Claude now saves files meant for you where the app can open them
* \[Claude Tag] Improved the GitHub banner in Claude Tag admin settings to say why GitHub isn't connected: not signed in, app not linked or not installed, sign-in expired, or SSO not authorized
* \[Code Review] Improved the Code Review check run to say when REVIEW.md instructions were cut or left out of a review for exceeding a size limit, naming the file and the limit

**69 bug fixes**

* Fixed writes through a symlinked path being judged by their in-tree spelling: the prompt names where the write lands, and `acceptEdits`, allow rules and auto mode no longer approve one landing outside
* Fixed auto mode retrying an action over and over when a safety check declined to review it; the action is now denied once, noting that retrying won't help
* Fixed auto mode denying actions over and over without pause when a safety check gave no answer; retries now back off, and the turn stops with a message after ten in a row
* Fixed Write calls failing validation when a model sends `path`, `file_text`, `file_content` or a stray `description` instead of `file_path` and `content`
* Fixed Ctrl+C or Ctrl+D pressed twice in most dialogs (`/model`, `/effort`, `/config`, `/status`, `/usage`, `/plugin`, `/sandbox`, `/permissions`, `/artifacts`, `/mobile`, `/login`, `/upgrade`, `/usage-credits`, `/install-github-app`, `/setup-bedrock`, `/setup-vertex`) quitting Claude Code instead of closing the dialog
* Fixed a click that only brought the terminal window to the front also triggering the item under the pointer — in search pickers, tab bars, agent/workflow rows, slash-command links and suggestion dropdowns
* Fixed a stray `n` closing dialogs and a stray `y` confirming them; Enter and Esc accept and cancel (bind `y`/`n` to `confirm:yes`/`confirm:no` in `keybindings.json` to restore)
* Fixed text fields in dialogs losing a typed letter, digit or Space to a keybinding on that key
* Fixed the prompt line staying scrambled on Windows terminals after invisible characters were removed on Enter; the screen is now repainted so you review the exact text that will be sent
* Fixed the invisible-character cleanup removing the zero-width non-joiner that Persian and Arabic text uses to attach a suffix to a Latin word or number, such as the plural of "PDF"
* Fixed voice dictation not stopping on Ctrl+C (the prompt cleared but the microphone kept recording), Esc not cancelling while a transcript was processing, and held Space starting dictation from the transcript view and vim NORMAL mode
* Fixed a model switch made from a host app (Claude Desktop, VS Code, SDK) while Claude is working causing a prompt-cache miss on the next prompt
* Fixed resumed fork subagents rebuilding their tool list instead of re-sending the one they first used, which broke prompt caching for that agent
* Fixed subagent hand-back messages showing an internal provenance preamble when expanded outside verbose mode
* Fixed `installed_plugins.json` keeping the install-time commit after updating a plugin from a GitHub repository or git URL that tracks a branch or tag
* Fixed skills in `~/.claude/skills/` being moved to `~/.claude/skills/.trash/` when a `manifest.json` in that folder listed their names
* Fixed the session feedback survey showing no hover highlight on light and ANSI themes
* Fixed `/workflows` briefly showing a one-row list before opening the only run
* Fixed the mouse wheel not scrolling selection lists with hidden options (such as `/model` and `/permissions`) in fullscreen mode
* Fixed a skill you switched off showing the same red ✘ as a plugin that failed to load in `/plugin` and `/skills`; off now shows a dim ◯
* Fixed multi-select option descriptions being indented under the option number instead of under the label
* Fixed the search box in `/plugin`, `/skills` and `/mcp` losing its right border in fullscreen mode
* Fixed `/mcp` showing △ in the server list but ⚠ in the detail view for the same server; the list, detail views and `/plugin` now all show ⚠
* Fixed Home and End doing nothing in the `/config` settings list and in selection lists such as `/model`, `/memory` and permission prompts
* Fixed PgUp/PgDn in the `/skills` menu wrapping past the first or last skill instead of stopping there
* Fixed Tab silently changing the selected setting's value in the `/config` list; it now does nothing there
* Fixed conversations failing on every turn with a "role 'system' must precede an 'assistant' message" API error
* Fixed conversations with the advisor on failing every turn with API Error 400 "Input tag 'advisor_20260301'" behind a proxy or gateway that doesn't support it; the request now retries without it
* Fixed a session failing on every turn and `/compact` when its saved history held a malformed notice about MCP tools that could not be loaded
* Fixed a crash when resuming a session whose saved transcript holds a malformed system message or a memory-saved notice without its file list
* Fixed one cause of long-running fullscreen sessions exiting with "Claude Code exited after an unrecoverable interface error": a damaged cached message list is now rebuilt
* Fixed Claude Code hanging when a settings file, or a file it re-reads after an edit, is replaced by a named pipe mid-read
* Fixed `/config` crashing and some on/off preferences being misread when a preference that has moved to `settings.json` still holds a value like `null` or `"false"` in `~/.claude.json`
* Fixed resuming a session with unfinished background agents, shells or workflows starting a model turn on its own before you typed anything
* Fixed messages sent to a background subagent being silently lost in headless and SDK sessions when the subagent was finishing its turn
* Fixed a finished subagent's report being lost when the conversation that launched it was compacted before the report was read
* Fixed background subagents being unable to use the LSP tool when an LSP plugin is active
* Fixed background shell tasks reporting benign non-zero exits (e.g. grep with no matches) as failures
* Fixed background sessions (`claude --bg`) being unable to run git, hooks, plugins and other helper programs when an environment variable handed to the session contained a NUL character
* Fixed Ctrl+C needing three or four presses to exit while background subagents are running; two presses now exit
* Fixed IDE selection being dropped when a sent prompt comes back into the input, such as pressing Esc to edit it, rewinding to it, or pressing Esc while startup hooks run
* Fixed a `!` shell-mode prompt stashed with Ctrl+S coming back as a plain prompt when restored, and `/` listing file paths right after stashing one
* Fixed `claude agents` showing a blank, unresponsive screen instead of an error when the temp directory is full, not writable or owned by another user
* Fixed an MCP server re-added under the same name after `claude mcp remove` still showing as needing authentication instead of reconnecting
* Fixed background plugin marketplace auto-update ignoring git credential helpers, so private-repo marketplaces were re-cloned every run or never updated
* Fixed `claude plugin update` clearing a plugin's recorded commit and moving it to version "unknown" when the official marketplace's snapshot file is a link or too large
* Fixed the Artifact tool silently disappearing when your organization's policy can't be loaded (for example behind a web proxy); Claude now says what's blocking it
* Fixed artifact republishes silently resetting stored database access rules or dropping the viewer profile scope when that capability was re-sent without them; they are now refused
* Fixed `/ultrareview` reporting a stopped cloud review as completed or as an error to retry, and waiting out the full timeout when its session was deleted or the signed-in account changed
* Fixed the Claude app showing a missing or stale context usage figure for Remote Control and cloud sessions right after /compact or /clear
* Fixed the Claude app's diff view for Remote Control and cloud sessions dropping a branch's committed files whenever there are also uncommitted changes
* Fixed cloud and self-hosted runner sessions failing with "Authentication failed" after waiting out a long overload during which the session's access token was rotated
* Fixed memory write conflicts in Cowork sessions showing Claude only the start and end of a memory file over about 10,800 characters, so the retried write dropped the middle
* Self-hosted runner: Fixed lifecycle-hook commits failing to sign under `--configure-git`
* Windows: Fixed background cleanup deleting a directory symlink or junction used to relocate `~/.claude/session-env`, `image-cache` or another cleaned-up folder
* Self-hosted runner: Fixed a turn that ended right at a `--retire-at` release losing its finished signal; the runner now briefly waits for the turn to be reported before stopping the session
* \[VSCode] Fixed the effort chip showing a stale saved effort level instead of the level the session runs at
* \[VSCode] Fixed Claude Code never starting when the Python extension hangs while activating; it now starts after 60 seconds without the Python environment
* \[VSCode] Fixed the plan approval card never offering auto mode: when auto mode is available, its first option is now "Yes, and use auto mode", as in the terminal
* \[VSCode] Fixed arrow-key navigation in the session list stopping after archiving or unarchiving a session from the keyboard
* \[VSCode] Fixed paste marker lines showing in your own messages after reopening a session
* \[Claude Code on the web] Fixed `gh` and GitHub API calls inside a cloud session on a GitHub Enterprise Server repository failing after about eight hours; the token now renews automatically
* \[Claude Code on the web] Fixed a routine that resumes an existing session running with its old prompt and name when it was edited moments before the scheduled run started
* \[Claude Code on the web] Fixed file links in a cloud session transcript that point outside the session's working directory opening a file card that never loads; they're now disabled and say why
* \[Claude Code on the web] Fixed auto mode refusing to retry a tool call because an approval prompt that expired unanswered, or was superseded by a newer message, had been recorded as your rejection
* \[Claude Tag] Fixed scheduled routines silently failing to run in Slack workspaces that were connected to Claude before the workspace joined its Enterprise Grid
* \[Claude Tag] Fixed Claude asking you to re-upload a Slack file when a brief file-scanning outage, not the file, was the problem; it now retries the scan and is told when the scanner is down
* \[Claude Tag] Fixed a bullet in Claude's Slack reply whose text starts with +, - or \* rendering as an empty bullet with a stray nested item; it now shows as one bullet with the character kept
* \[Claude Tag] Fixed the Slack notice for a failed cloud environment setup script sometimes being a generic "mention me to retry"; it now names the setup script and says to fix it first

**2.1.278**

September 19, 2026

* Changed auto mode for Claude API and Enterprise users, and on Bedrock, Vertex, Foundry and gateways, to default to the server-side classifier, which does not charge for classifier overhead (`CLAUDE_CODE_AUTO_MODE_SERVER=0` opts out on Bedrock, Vertex, Foundry and gateways); warns on billed fallback. See [https://code.claude.com/docs/en/auto-mode-classifier-billing](https://code.claude.com/docs/en/auto-mode-classifier-billing)
* Added an `Auto mode server` row to `/status` showing whether this session's auto mode classifier runs on the server

**2.1.277**

September 18, 2026

**Added**

* Added AGENTS.md support: in a project with no CLAUDE.md, Claude Code reads AGENTS.md instead; change it under "Project instructions" in `/config`
* Added `CLAUDE_GATEWAY_PROXY_IS_EGRESS_BOUNDARY=1` for Claude apps gateways whose only egress is a forward proxy: every outbound request hands the proxy the hostname instead of resolving it locally
* Added an optional `headers:` map on Claude apps gateway upstreams, to send static headers to a proxy you run in front of a provider
* Added a line saying a background task's update is waiting when it finishes while a panel such as `/tasks` is open
* \[VSCode] Added a Sign out row to the panel menu, with `/logout` in the typed command menu
* \[VSCode] Added background shells and other running tasks to the agent map, each with a Stop, and a typed `/tasks` that opens it
* \[VSCode] Added a Copy response button on responses and a typed `/copy`
* \[VSCode] Added a one-time notice when inactive sessions are archived automatically, and an "Unarchive all" action on the Archived sessions group
* \[VSCode] Added the session's cost and token usage to the Account & usage dialog and the session manager where plan limits do not apply (Vertex, Bedrock, Foundry, API key)
* \[Claude Code on the web] Added Personal and Organization sections to the environment picker on Team and Enterprise plans, and admins can now share a personal environment with the organization

**Changed**

* Changed Fable to always appear in `/model` on the Anthropic API; it is greyed out only when your organization's settings disable it
* Changed the Bash sandbox instructions on Bedrock, Vertex and Foundry to the first-party wording, which frames the sandbox as the boundary of what the task was given
* Changed `/ultrareview` in non-interactive sessions to refuse when the repository has no base branch or shared history
* Changed subagent results to reach the main agent under a header marking them as subagent output, with the result indented, so text in a subagent's result cannot pass as the session's own instructions
* Changed workflow scripts' computed `agent()` prompts on Bedrock, Vertex and Foundry to reach the subagent framed as script-authored text, so the safety classifier does not read them as the user
* Removed the background Haiku auto-title request from `claude -p` runs launched outside an SDK or IDE
* Removed the deprecated TaskOutput tool; Claude reads a background task's output file with Read instead, and the `taskOutputMaxChars` setting and `TASK_MAX_OUTPUT_LENGTH` no longer have any effect
* \[Claude Code on the web] Changed organization environments to open as a read-only summary from the Code tab on Team and Enterprise plans, with editing under Admin settings → Cloud environments
* \[Claude Code on the web] Changed the admin Claude Code setting labeled "Web" to "Cloud sessions" and removed the redundant read-only Mobile row beneath it
* \[Claude Tag] Changed the Pylon credential preset in Claude Tag access bundles so admins can point it at Pylon's EU host

**10 improvements**

* Improved session start-up for SDK and headless (`-p`) use: the first turn no longer waits on the per-directory CLAUDE.md lookup
* Improved the Claude apps gateway's loopback error messages to name `CLAUDE_GATEWAY_ALLOW_LOOPBACK`
* Improved `/plugin` Installed: an MCP server listed apart from its plugin now shows which plugin it belongs to
* Improved `claude plugin install` on an already-installed plugin: it now says when the marketplace offers a newer version and names the `claude plugin update` command
* Improved the startup notice overflow line under the logo: it now reads "N more notices hidden" instead of "+N more · /status"
* Improved prompt handling: invisible Unicode formatting and tag characters in a prompt are removed and the cleaned prompt is shown for review before it is sent
* Improved `/ultrareview` when there's nothing to review: messages say which case you're in, offer a command that reviews your latest commit, and a new repository's first commit is reviewed in full
* Improved artifact link handling so Claude reads claude.ai artifact links with the Artifact tool instead of WebFetch when that tool is available
* Improved the dangerous-rm permission prompt to name the flagged rm command and suggest a `${VAR:?}` guard, so headless runs can recover
* Improved the Artifact tool's permission prompts: shorter sentences, pages and artifacts named by title or file name, and links listed after the text

**57 bug fixes**

* Fixed `claude -p` and Agent SDK sessions that could hang with no result after an internal error; they now report the error and exit with code 1
* Fixed conversations failing every request with "text content blocks must be non-empty" when an earlier assistant turn held an empty text block beside other content, including after `--resume`
* Fixed being unexpectedly logged out when an older Claude Code build (for example an IDE extension's bundled CLI) runs on the same machine as the current one
* Fixed interactive start-up hanging or showing an error for `ANTHROPIC_API_KEY` users when `~/.claude.json` holds a malformed `customApiKeyResponses` value
* Fixed update checks erroring every 30 minutes, and `claude update` hanging when a minimum or maximum version is set, if a proxy returns an invalid version; a malformed `minimumVersion` is now ignored
* Fixed `claude update` on winget- or apk-managed installs reporting "up to date" when the version lookup failed
* Fixed `claude plugin install` sometimes failing and breaking the installed copy when reinstalling a plugin version that a session or another program was using; an unchanged copy is now left alone
* Fixed Grep and Glob reporting no matches when the search could not start because the system was out of processes, memory or file handles; they now return an error saying so
* Fixed the Write tool silently ending the turn as a declined permission when the target path is an existing directory; it now reports a clear error
* Fixed the Edit tool treating an escaped backslash followed by `uXXXX` text as a `\uXXXX` escape, which could make an edit of a non-ASCII character rewrite an escaped backslash sequence instead
* Fixed the Edit tool reporting "Invalid regular expression: regular expression too large" instead of "String not found in file" when a very large edit containing non-ASCII text did not match the file
* Fixed a turn ending early with "Path contains null bytes" when a tool call's file path contained `\u0000` written as an escape sequence; escaped control characters now stay as literal text
* Fixed background sessions (`claude --bg`) exiting when a plugin's LSP server exited or closed its stdin
* Fixed a crash ("Type error") when opening `/mcp` or `/plugin manage` with a malformed `claudeAiMcpEverConnected` value in `~/.claude.json`
* Fixed a crash at launch when `~/.claude.json` holds a malformed `theme` value
* Fixed a crash ("unrecoverable interface error") when the prompt held text containing terminal color codes, for example a prompt recalled from history or text loaded from the external editor
* Fixed a crash when resuming a session whose saved history holds an assistant message stored as a plain string
* Fixed sessions on slow or heavily loaded machines sometimes exiting with "Claude Code exited after an unrecoverable interface error" when the first spinner appeared
* Fixed a rare case where the screen could stop updating for the rest of the session after an internal rendering error
* Fixed a rare case on Windows where a turn could stop with an error such as "Out of memory" right after Claude replied, so that reply's tool calls never ran
* Fixed sessions continued after `/clear` (restart, `--continue`, `--resume`) missing part of their first message when a SessionStart hook printed output, causing a full prompt-cache miss
* Fixed messages from other agents (such as a subagent's SendMessage) that arrived mid-turn showing up below the "Ran N shell commands" row instead of where they arrived
* Fixed the "copied" notice not appearing after drag-selecting text in the fullscreen `/resume` picker and other panels that cover the prompt area
* Fixed `$TMPDIR` expanding empty in Bash commands that run outside the sandbox while sandboxing is enabled
* Fixed WebFetch and WebSearch in Cowork cloud sessions not telling Claude why a request was refused, such as a used-up fetch budget or an admin policy
* Fixed the Claude apps gateway's telemetry relay ignoring a collector hostname or domain listed in `NO_PROXY` when a proxy is set
* Fixed one malformed `strictKnownMarketplaces` or `blockedMarketplaces` entry silently disabling the whole enterprise marketplace policy
* Fixed failed auto-updates leaving large staged downloads behind in `~/.cache/claude/staging`
* Fixed `/plugin` not stripping terminal control characters from messages on the Installed tab, such as the error of a failed plugin update
* Fixed `/plugin` → Installed and `/skills` crashing when a skill or legacy command is named like a built-in Object property such as `constructor` or `toString`
* Fixed `/plugin` closing with no message when every install in a multi-select failed
* Fixed uninstalled plugins reappearing as "failed to load" rows in `/plugin` Installed, and Remove not clearing such a row
* Fixed plugins from the official marketplace being recorded without their commit in `installed_plugins.json`, and `installed_plugins.json` keeping the old commit after updating a pinned-commit plugin
* Fixed plugin reload previews keeping every previewed copy of a plugin archive unpacked until exit, and overwriting the cached `--plugin-url` archive a reload falls back to when its download fails
* Fixed Remote Control session bookkeeping failing when `~/.claude.json` holds a malformed placeholder record
* Fixed the error after a revoked claude.ai login blaming an expired Anthropic profile; it now leads with `/login`
* Fixed typed or pasted text occasionally coming out scrambled in the `claude agents` dispatch input during key repeat or very fast input
* Fixed a crash ("unrecoverable interface error") when resuming a session whose saved transcript contains a stop hook summary without a well-formed hook list
* Fixed Enter on a selected agent panel row doing nothing when `keybindings.json` rebinds Enter in the Chat context, for example to `chat:queueSubmit`
* Fixed PDF page reads on Windows failing when the working folder's path is long (about 120 characters or more)
* Fixed a headless resume (`claude -p --resume`, the SDK, a VS Code extension window reload) starting the session's cost and usage totals at zero; headless sessions now save their totals at exit
* Fixed project skills from the main repository not loading in `--worktree` sessions when `.claude/skills` is untracked
* Fixed a `sandbox.excludedCommands` glob exempting an entire compound Bash command from the sandbox when only one part matched; every part must now match
* Fixed resumed subagents and teammates re-rendering the MCP tool definitions they had loaded, which broke prompt caching for that agent
* Fixed rate-limited artifact publishes telling Claude to stop retrying; Claude is now told nothing was published and when to send the same publish again
* Fixed attachments recorded earlier in a conversation being re-rendered after a resume or relaunch, which dropped extended thinking and missed the prompt cache
* Fixed Console sign-in showing only "Request failed with status code 400" when the server refuses to create an API key; it now shows the server's message
* Fixed messages typed while Claude is still working sometimes being ignored by the model
* \[VSCode] Fixed the "General config" menu row showing `/config` usage text instead of opening settings, and made typed `/mcp`, `/hooks`, `/memory`, `/rewind` and similar commands open their dialogs
* \[VSCode] Fixed the effort slider's level not persisting into later sessions on a model that already had a level saved with `/effort`
* \[VSCode] Fixed Auto missing from the mode picker for conversations opened in an already-used panel when the saved model setting is a differently-cased alias such as "Sonnet"
* \[VSCode] Fixed `/fast` not saving fast mode as the default, so it was lost when the extension relaunched Claude Code
* \[Claude Code on the web] Fixed a cloud environment saved with Custom network access and no domains silently reverting to Trusted; the dialog now asks for at least one domain
* \[Claude Tag] Fixed routines created in a Slack channel on an Enterprise Grid org-wide install failing to read other public channels in their workspace when they ran
* \[Claude Tag] Fixed the "Learn more" links on credential presets in Claude Tag access bundles to open each vendor's credential-setup page instead of a generic API reference
* \[Claude Tag] Fixed Google Cloud credential forms in Claude Tag access bundles: a refused key file now says why, the website and scopes stay locked, and a rejected rotation keeps the pasted key
* \[Claude Tag] Fixed the network events log in Claude Tag admin settings showing no response status for requests through connections that use AWS signing, client certificates or a custom CA

**2.1.276**

September 18, 2026

* Fixed every request failing with `400 … Input tag 'advisor_20260301'` when `ANTHROPIC_BASE_URL` points at a proxy or gateway (2.1.275 regression)

**2.1.275**

September 17, 2026

**Added**

* Added the signed-in account to Claude apps gateway sign-in: when the gateway names it, you confirm it before the credential is saved, and `/status` shows it
* Added a send-now key (ctrl+enter, or ctrl+x ctrl+s) that interrupts the current turn and sends all queued messages at once; sent and queued messages show in gray until the model receives them
* Added a startup warning when a configured `otelHeadersHelper` fails, so sessions that silently export no telemetry are noticed
* Added syncing of the skills and plugins enabled on your claude.ai account to terminal sessions signed in with it; opt out with `syncClaudeAiSkills: false` or `syncClaudeAiPlugins: false`
* Added `/plugin install <plugin> --marketplace <source>`, which offers to add the marketplace before installing the plugin
* \[VSCode] Added viewing, editing and deleting a saved memory inside the Memory dialog
* \[VSCode] Added sending an attached image without typing any text
* \[VSCode] Added a Retry link to the MCP servers dialog when the server list fails to load
* \[VSCode] Added accept and reject buttons under each change in the proposed-change diff tab, so an edit can be reviewed change by change
* \[Claude Code on the web] Added a "New routine" button to the page shown when a routine link no longer resolves, next to the link back to your routines list
* \[Claude Tag] Added attach conditions for access bundles in Claude Tag settings: an Owner can let a bundle also apply in channels with guests or Slack Connect channels, not just member-only
* \[Claude Tag] Added Amazon CloudWatch, CloudWatch Logs, Amazon SNS, Google Cloud Monitoring and Cloud Logging presets to an access bundle's Credentials tab in Claude Tag admin settings
* \[Claude Tag] Added Datadog presets for the US3, AP1, AP2 and US1-FED sites; new Datadog connections are now limited to Datadog's read and query API routes

**Changed**

* Updated `/logout` for Claude apps gateway sign-ins to also end the session on gateways that advertise token revocation
* Changed hosted sessions to keep an unanswered permission prompt up after a container restart, instead of asking again
* Changed the Artifact tool to ask for a one-word tab icon on a first publish instead of an emoji favicon
* Changed Claude in Chrome in auto mode to skip the extension's per-site check for classifier-approved calls, as bypass mode does, fixing `browser_batch` "Permission denied" after a redirect
* Changed plugins installed from an npm source to be fetched with `npm pack --ignore-scripts` and integrity-verified, so a package's install scripts no longer run
* Changed scheduled and Run now routine runs to save data to, and republish the page of, an artifact you can edit without asking; public artifacts, first publishes and deletes still ask
* Removed the startup notice that told you a one-off scheduled routine had run since your last session
* \[VSCode] Changed New session in a Claude editor tab to open in the sidebar when Preferred Location is set to Sidebar, instead of always opening another tab
* \[VSCode] Changed a message sent while Claude is working to wait at the bottom of the conversation until Claude starts on it

**13 improvements**

* Improved prompt caching for a `--system-prompt` that contains a `__SYSTEM_PROMPT_DYNAMIC_BOUNDARY__` line: the text above it is now cached globally, as the SDK's array form already is
* Improved the `/desktop` error when Claude Desktop does not open: it now says why and what to do next
* Improved the Artifact tool's publish and read results: they now say who can open the page and what the owner's Share menu offers
* Improved artifact publish results: they name the tab icon sent, warn when the page contains a NUL byte, and retry a flaky fetch of the newer page to merge after a stale publish
* Improved pasted and attached images: they are now saved where Claude can open them as files without a permission prompt, including in Desktop and VS Code
* Improved the Artifact tool's guidance so Claude updates a shared artifact in place when you were given edit access to it, instead of publishing a separate copy
* Improved plan-usage reads: editor windows and non-interactive sessions on one machine now share a read made in the last minute instead of each calling the usage endpoint
* Improved the `ListPlugins` tool description so Claude knows it lists plugins enabled on your claude.ai account, not plugins installed locally with `/plugin`
* Improved responsiveness when the terminal is slow or paused: output no longer falls further behind while the terminal catches up
* Improved Write and Edit results for files in the synced account-skills folder: they now say the change is not saved to your account and how to save it
* \[VSCode] Improved the agent map: the pill counts running agents and turns red after a failure, the main agent stays in view while the map scrolls, and agents sort by state then end time
* \[Claude Code on the web] Improved what Claude tells you when asked to edit, delete or run a routine it didn't create: it now links to the routine's page so you can do it yourself
* \[Claude Tag] Improved Claude's notices in Enterprise Grid channels shared across workspaces: they now say when no workspace is set up yet, or why only organization defaults apply

**60 bug fixes**

* Fixed a restored memory file's age note changing between requests after a compaction or resume, which caused prompt cache misses
* Fixed `--forward-subagent-text` stream-json and SDK output dropping the messages of subagents spawned by a `context: fork` skill, and of forked skills invoked by a subagent or another forked skill
* Fixed @-mention file suggestions being buried below MCP resources when using a custom `fileSuggestion` command or typing `@.`/`@./`
* Fixed fullscreen mode placing background-task completion notices beneath a long turn's collapsed tool row instead of where they arrived; each notice now closes the open row
* Fixed `claude plugin marketplace update` deleting a GitHub marketplace's local copy when the fetch failed and the marketplace was named after its repository
* Fixed plugin and marketplace messages, logs and `claude plugin marketplace list` showing a password or token stored in a git, ssh or marketplace URL
* Fixed a resumed cloud session leaving an unanswered question open in the transcript after a queued message superseded it
* Fixed vim mode placing the cursor one character right after a dot-repeated "!" or a fast-typed "i!" switched a non-empty prompt into shell mode
* Fixed fullscreen mode freezing or blanking for several seconds when scrolling up past a large file diff
* Fixed a stray `</ccmemory>`-style closing tag occasionally appearing in responses
* Fixed plugin messages, logs and the VS Code plugin dialog showing the wrong server for some git addresses
* Fixed a terminal `API Error: 400` on every turn for users behind a network gateway that rewrites API error responses when a beta request header is rejected
* Fixed sandboxed Bash commands on Linux reporting exit code 0 for failed commands when the shell is zsh
* Fixed the Read tool hanging instead of reporting an error when part of a large file could not be decoded under memory pressure
* Fixed `--resume`, the resume picker preview, resumed background agents and the transcript view failing on a session whose saved history contains a malformed task-reminder or @-file attachment entry
* Fixed a crash when resuming a conversation whose transcript contains a malformed message entry, and a fullscreen crash when such a conversation received new messages while scrolled up
* Fixed sessions failing to resume or start when their saved transcript contains a malformed message content block
* Fixed Grep, Glob and @-file suggestions hanging or running out of memory on searches over the 20MB output cap, and system ripgrep reporting "no matches" instead of an error after a flood of warnings
* Fixed `/rewind` in a forked or background session restoring a zero-filled or truncated file when the session's file-history backups could not be fully copied
* Fixed fullscreen sessions sometimes exiting with "Claude Code exited after an unrecoverable interface error" when typing fast or holding a key with the slash-command dropdown open
* Fixed background sessions crashing and restarting their worker when a command fed through stdin ran on a machine that had run out of file descriptors
* Fixed a crash at launch when `~/.claude.json` holds a malformed `mcpNeedsAuthNoticed` value
* Fixed `--resume` and `--continue` dropping a conversation's earlier thinking when a built-in tool it started with has since been switched off by a server-side flag
* Fixed text selected with the mouse in the fullscreen `claude --resume` session picker never reaching the clipboard
* Fixed plugin reload previews replacing a running session's extracted plugin files when the plugin was loaded from a `--plugin-dir` or `--plugin-url` archive
* Fixed self-hosted runners with `--drain-wait-sec` losing the final result of a turn that finished during a SIGTERM drain; the runner now waits briefly for the turn to be reported
* Fixed `SubagentStop` hooks with a specific `matcher` firing for every stopping subagent whose agent type was empty
* Fixed sandboxed Bash commands being unable to write to project directories named `hooks/` or `config/`
* Fixed Artifact updates failing with "File not found" after a session resumes on another machine or its scratchpad is cleared: the page's last published version is restored
* Fixed `/update-config` writing `Write(path)` permission rules, which file permission checks don't match, instead of `Edit(path)` rules
* Fixed four dead documentation URLs (Pricing, Computer Use, Skills, CLI) in the bundled claude-api skill's live-sources table
* \[VSCode] Fixed the transcript creeping toward the bottom in small steps while a permission card waits and content keeps arriving
* \[VSCode] Fixed rewound and forked conversations not keeping the permission mode you had picked for the original conversation
* \[VSCode] Fixed an empty `CLAUDE_CONFIG_DIR` entry in the `environmentVariables` setting making Claude Code keep its files in the workspace
* \[VSCode] Fixed plugin install links opening the Manage plugins dialog for plugin names and marketplace addresses that can't be used in a link
* \[VSCode] Fixed Remote Control staying shown as connected after a turn-off that Claude Code reported as failed; it now shows as off
* \[VSCode] Fixed the scroll to the bottom on send stopping short of the reply when the reply starts arriving during the scroll
* \[VSCode] Fixed the agent map showing agents a crash left unfinished as stopped instead of failed once the session is reopened
* \[VSCode] Fixed the "Continuing the step" notice not appearing, and the continue limit resetting, after a reload that follows a crash with background tasks still running
* \[VSCode] Fixed the session list showing when a session was last reopened, such as after a window reload, instead of when its last message was sent
* \[VSCode] Fixed "Fork conversation from here" failing on the message right after one sent while Claude was working
* \[VSCode] Fixed the prompt cache clock showing too few minutes after reopening a session with a message sent while Claude was working
* \[VSCode] Fixed a background agent that finished while Claude was running a tool losing its completion notice, and its result on the agent map, after a window reload
* \[VSCode] Fixed a rare case where text selected in a git-ignored file could be sent to Claude after the extension was unresponsive for several seconds
* \[VSCode] Fixed renaming a running session reverting to the generated name (regression in 2.1.269)
* \[VSCode] Fixed slash commands typed while Claude is responding being sent to the model as text instead of running once the response finishes
* \[VSCode] Fixed unreadable code in the plan preview and the Hooks and Permission rules dialogs with the High Contrast Light theme
* \[VSCode] Fixed `/remote-control` being ignored while Remote Control is still connecting: running it again now turns Remote Control off immediately
* \[VSCode] Fixed the conversation pulling you back to the bottom while a reply streams after you scroll up, and added a `claudeCode.scrollToBottomOnSend` setting to turn off the jump on send
* \[VSCode] Fixed the Manage plugins dialog showing a password or token that was typed into a marketplace URL
* \[Claude Code on the web] Fixed routine "paused" and "on hold" notifications being cut off mid-sentence; the paused-subscription notice now says to turn the routine back on yourself
* \[Claude Code on the web] Fixed cloud environments with a very long allowed-domains list saving fine and then failing every session start; saving now fails up front and says how much to trim
* \[Claude Code on the web] Fixed Claude's guidance when a cloud session on a personal account is denied GitHub access: it now links to claude.ai/connect-github instead of an admin settings page
* \[Claude Tag] Fixed S3 uploads from recent AWS CLI and SDK versions failing with a 502 error when sent through an AWS connection
* \[Claude Tag] Fixed Claude treating a channel as inactive, and skipping untagged messages there, while it was still posting in that channel from a routine or a thread
* \[Claude Tag] Fixed a thread's "Claude \[task]" display name reverting to plain "Claude" after the session behind that thread was refreshed or restarted
* \[Claude Tag] Fixed the model you switched to in a Slack thread silently reverting to the channel's default after that thread's session was restarted or refreshed
* \[Claude Tag] Fixed Claude sometimes replying twice when another app or bot @mentioned it in a top-level channel message
* \[Code Review] Fixed reviews occasionally dropping part of their analysis when one of the reviewing agents returned its findings in an unexpected format
* \[Code Review] Fixed pull requests with more than 100 Claude reviews getting a full re-review on every clean merge from the base branch instead of the lighter merge-focused review

**2.1.274**

September 17, 2026

**Added**

* Added a visible warning when memory usage is critical, with steps to free memory or restart safely
* Added `CLAUDE_CODE_MCP_STARTUP_WAIT_MS` to bound how long the first non-interactive turn waits for connecting MCP servers (`0` = don't wait)
* Added `effort` attribute to the `claude_code.llm_request` OpenTelemetry trace span, matching the `api_request` event
* Added `claude_code.managed_settings_resolved` OTel event: managed-settings sources and policy helper state; redacted settings and digests with `OTEL_LOG_MANAGED_SETTINGS=1`
* Added `store.connect_timeout_seconds` to the Claude apps gateway config to lengthen the Postgres connect timeout (default 5 seconds), and improved the boot error when the database is unreachable to point to `store.postgres_url` and the configured timeout
* Added `enduser.sub`, the IdP subject, to the telemetry Claude Desktop and Cowork send through a Claude apps gateway
* Added a Claude apps gateway warning when a replica has more requests open than the 256 it sends upstream at once, and a startup log line showing that limit
* Added click-to-expand for collapsed teammate and agent messages in fullscreen mode
* \[VSCode] Added continuation of the step a window reload interrupted, labeled in the chat, with a Claude Code: Continue After Reload setting to turn it off
* \[VSCode] Added Memory and Instructions entries to the Customize menu: Memory shows the auto-memory toggles, the saved memories and the memory folders, and Instructions edits the CLAUDE.md files
* \[VSCode] Added a `claudeCode.lockEditorGroups` setting to stop Claude from locking the editor groups it opens in
* \[Claude Code on the web] Added a "Compare against" branch picker to a cloud session's diff view, so you can diff its changes against any branch instead of only the base branch
* \[Claude Tag] Added a Guests setting to the Add channel and Add workspace forms in Claude Tag admin settings, so owners can pick Inherit, Allow, Channel only or Restrict up front

**Changed**

* Changed Bedrock, Vertex, Foundry and telemetry-disabled installs to use the v2 MCP client and MCP 2026-07-28 negotiation with direct HTTP servers by default, as other installs already do (opt out: `MCP_SDK_GENERATION=v1` or `MCP_PROTOCOL_NEGOTIATION=legacy`)
* Changed `/code-review` to use leaner inline review prompts for every model that has no tuned settings of its own, instead of spawning many review subagents
* Changed `"type": "sdk"` MCP entries in `.mcp.json`, settings, plugins and agent files to be skipped with a warning: only an SDK host application can register in-process servers
* Changed artifact watching in local sessions: a new version published elsewhere no longer starts a turn; Claude learns of it from a later Artifact tool result
* Changed plugin and marketplace clones to leave Git LFS files as pointers instead of downloading them; `git lfs pull` in the checkout fetches them
* Changed self-hosted runners to skip a read-only repository the git host refuses at the access check instead of failing the session start
* Changed the `/status` GitHub line to read "Cloud sessions", and `/web-setup`, `/ultrareview`, and teleport messages to say "cloud session" instead of "Claude Code on the web"
* \[VSCode] Changed the default global gitignore file to `$XDG_CONFIG_HOME/git/ignore` when `XDG_CONFIG_HOME` is an absolute path
* \[Claude Code on the web] Changed routines to skip a run and retry for up to 72 hours when the owner's GitHub connection is missing, instead of switching the routine off at the first failed check
* \[Claude Code on the web] Changed a routine's on-hold notice: when your subscription is paused it now tells you to turn the routine back on yourself instead of promising an automatic resume
* \[Claude Tag] Removed the repeated guest-attribution note Claude appended to a Slack canvas each time it edited one in a channel using the "Channel only" guest setting

**13 improvements**

* Improved startup in `--input-format stream-json` sessions: the first turn no longer waits up to 2s for still-connecting MCP servers whose tools tool search defers; they arrive on a later turn
* Improved Monitor tool notifications: a script's final output and its exit now arrive as one notification instead of two, saving a model turn
* Improved Artifact tool errors: when you are not signed in to claude.ai the terminal now says so on the first attempt, and Claude is told to stop retrying a rejected call sooner
* Improved artifact publishing: a publish built on an older version is stopped before it is sent, with the newer page to merge
* Improved safety checks before removing an agent worktree that contains submodule checkouts
* Improved `OTEL_LOG_RAW_API_BODIES=file:<dir>` output: a new `index.jsonl` and `request_body_id` / `message.id` event attributes link each response to its request file and transcript message
* Improved Claude apps gateway boot: it now tries the first Postgres connection up to three times before exiting, so a database that is reachable a few seconds late no longer fails the boot
* Improved the Claude apps gateway's spend-limit check under load: it now takes one database round trip instead of four, so fewer checks time out on a busy gateway
* Improved Claude apps gateway sign-in rate limit errors: `/login` now explains the refusal, and the gateway log says which limit was hit and which setting to change
* \[VSCode] Improved screen reader navigation of the conversation: each message is announced as "You" or "Claude", with the tool name for tool steps
* \[Claude Tag] Improved Claude's live progress checklist in Slack: capped at 2,000 characters, reposted at most every 15 minutes in busy threads, with older "Latest task list" links updated
* \[Code Review] Improved how Code Review words each posted finding: short plain sentences that say who is affected, where the code goes wrong, and the fix up front
* \[Code Review] Improved the check-run card and PR comment when a review is skipped because of an organization limit: each cause now links the admin page that fixes it

**71 bug fixes**

* Fixed sessions getting stuck endlessly retrying "unexpected tool_use_id" 400 errors: corrupted transcripts now self-heal where possible, and otherwise a clear error (with a `/rewind` hint) ends the loop
* Fixed MCP servers configured as `http` that only speak legacy HTTP+SSE failing to connect when they answer the first request with 422 or another 4xx error
* Fixed Streamable HTTP MCP tool calls timing out after about 5 minutes even when a longer per-server `timeout` was set
* Fixed MCP prompts and resources not refreshing when a server sends list-changed notifications without declaring `listChanged`
* Fixed MCP tool calls refused with 403 insufficient_scope being reported as an expired sign-in: the error now names the missing permissions and points to `/mcp` re-authentication
* Fixed hook-driven sessions (such as an active `/goal`) ending with "Prompt is too long" instead of compacting when the context overflowed again after a reactive compaction
* Fixed an active `/goal` being lost when resuming (`--continue` / `--resume`) a session that had compacted
* Fixed `claude agents` losing `--model`, `--effort`, `--permission-mode`, `--allow-dangerously-skip-permissions` and `--agent` after an auto-update relaunch
* Fixed a per-turn slowdown when a language server publishes project-wide diagnostics for thousands of files
* Fixed subagents with `model: "opus"` on Bedrock, Vertex or Foundry leaving the session's model when its id has no recognizable model family (unless `ANTHROPIC_DEFAULT_OPUS_MODEL` is set)
* Fixed self-hosted runner sessions failing every turn with a 401 after a few failed token refreshes, until the next scheduled refresh; the runner now keeps retrying, and fetches a new token after a 401
* Fixed clickable links to local file paths doing nothing in VS Code and other terminals that require a `file://` URI
* Fixed the transcript renumbering ordered lists in your own messages (typing "3. 2. 1." displayed "3. 4. 5."); numbers and "N)" markers now show as typed
* Fixed AskUserQuestion preview notes being attached to a previously chosen option instead of the highlighted one
* Fixed AskUserQuestion preview mode dropping the highlighted option when submitting a note with Enter
* Fixed a resumed background agent keeping half of an interrupted tool batch when one of its calls was approved with a message
* Fixed a local `claude -p --resume` started with `CLAUDE_CODE_RESUME_INTERRUPTED_TURN` not reporting background tasks the previous process left unfinished
* Fixed the first turn of a cloud session sometimes starting without the tools of an SDK-hosted MCP server that was still connecting
* Fixed background agent notifications claiming the agent had no live background work when it was still waiting on its own background task and would resume
* Fixed error hints in Claude Desktop sessions to suggest slash commands like `/usage-credits` instead of CLI flags that cannot be used there
* Fixed `/schedule` saving a routine's prompt without its message role when Claude writes the routine in the shape that listing routines returns
* Fixed `/status` not showing the `apiKeyHelper` failure that its own error banner told you to check
* Fixed `/fast on` in non-interactive sessions reporting on and then turning off under an organization's managed fast mode policy; it now says the organization has disabled it
* Fixed the Artifact tool asking you to approve an update to an artifact that it then refused because the session had not read the latest version
* Fixed Cowork and claude.ai cloud sessions with network access on treating reads of a teammate's artifact as if network access were off
* Fixed a plugin or marketplace directory with no git repository of its own taking its version from an enclosing git repository, such as a git-managed `~/.claude`
* Fixed `--strict-mcp-config` with an empty `--mcp-config` holding the first non-interactive turn for up to `MCP_TIMEOUT` on incidental MCP servers
* Fixed Stop prompt hooks re-sending their whole prompt on every block in a conversation; repeat blocks now name the condition with a 500-character label
* Fixed extra empty editor windows opening at startup on Linux under Wayland when running inside the Cursor or VS Code terminal
* Fixed an unhandled promise rejection in the Claude apps gateway when Postgres drops a connection during a spend check
* Fixed Claude apps gateway cutting every open stream on SIGTERM: it now lets in-flight requests finish for up to 25 seconds before exiting (`CLAUDE_GATEWAY_DRAIN_TIMEOUT_MS`)
* Fixed `installed_plugins.json` being rewritten on nearly every start-up when plugin policy comes from remote managed settings, which made Claude Desktop reload every open session's plugins
* Fixed headless and SDK sessions making a separate model call for every background task that finished; completions already queued are now answered by one call
* Fixed the Bash tool re-sourcing the shell profile (a multi-second stall on the next command) after every plugin reload; it now does so only when the plugins' `bin/` directories changed
* Fixed plugins with a top-level `$schema` in `hooks/hooks.json` showing an "unknown key" notice
* Fixed MCP connection errors and the MCP login tool's description showing secrets resolved from `${VAR}` placeholders in MCP configs
* Fixed Bash permission checks for commands that loop over or assign certain special shell variables; these commands now ask for permission
* Fixed worktree-isolated sessions accepting Bash commands with certain nested shell expansions; these are now refused
* Fixed the Edit permission prompt preview sometimes showing a different location than the approved edit in files with multi-byte characters
* Fixed background commands being stopped after 30 idle minutes on machines under mild memory pressure; they're now stopped only when memory is critically low, and the debug log says why
* Fixed a message a subagent sends to the main session disappearing from the Claude Desktop transcript after a relaunch
* Fixed a plugin loaded from a `.zip` being served from a stale extraction after several overlapping reloads
* Fixed a sub-agent's progress summary being replaced by a runaway multi-paragraph reply
* \[VSCode] Fixed a `/btw` side question asked in a new conversation's first seconds occasionally showing another session's side-question history
* \[VSCode] Fixed a brief freeze when the extension first looks up your global gitignore file
* \[VSCode] Fixed a message sent while Claude was running a tool disappearing from the conversation after a window reload
* \[VSCode] Fixed the Manage Plugins enable toggle and MCP servers dialog rows being unreachable from the keyboard
* \[VSCode] Fixed sign-ins and sign-outs made in a terminal not showing until a reload after `CLAUDE_CONFIG_DIR` changed in the Environment Variables setting
* \[VSCode] Fixed Edit diffs in the chat being cut off at the bottom at some panel widths and for long wrapped lines; diff boxes now fit the rows shown
* \[VSCode] Fixed overlapping settings writes from the extension leaving `~/.claude/settings.json` unparseable or dropping a setting
* \[VSCode] Fixed Open in New Tab (Ctrl/Cmd+Shift+Esc) sometimes leaving the new tab's message box unfocused, so typing went nowhere until you clicked it
* \[VSCode] Fixed reopening a closed Claude tab splitting the editor layout when its locked group still holds another Claude tab and a file
* \[VSCode] Fixed New session opening another locked editor group whenever a file tab shared the group with your Claude tab
* \[VSCode] Fixed session names shifting sideways in the session picker while typing a search query
* \[VSCode] Fixed the plan review card cutting off its Send feedback button and reason field when a plan has several comments; the comment list now scrolls
* \[VSCode] Fixed inline code and code blocks in chat replies being unreadable under the High Contrast themes
* \[Claude Code on the web] Fixed git operations in cloud sessions failing with "service unavailable" when GitHub's token renewal briefly errors
* \[Claude Code on the web] Fixed editing a routine occasionally making it fire twice or re-enabling a routine that had just been paused
* \[Claude Code on the web] Fixed commits in cloud sessions occasionally failing with a signing error for a few minutes after the session's credentials refreshed
* \[Claude Code on the web] Fixed the toast after saving a routine whose GitHub trigger couldn't be linked to show the reason, such as a per-repository trigger limit, instead of only "edit to retry"
* \[Claude Code on the web] Fixed sessions sometimes flipping back to unread right after you mark them read
* \[Claude Tag] Fixed Claude not answering when another Slack app or bot @mentions it; the tag now gets a reply and wakes Claude in a channel it had stopped following after days of inactivity
* \[Claude Tag] Fixed Claude missing another app's message that tagged @Claude right after a new Slack channel was created; it's now delivered once Claude has joined
* \[Claude Tag] Fixed Claude folding a follow-up sent minutes after its last Slack message into it as a silent edit; late updates such as blockers now post as a new reply that notifies
* \[Claude Tag] Fixed Claude's Slack search failing with an error whenever it searched within a single channel; it now returns that channel's matching messages
* \[Claude Tag] Fixed a safety-filter stop silently resetting a Slack thread's context when nobody was waiting; Claude now always says so and no longer cancels background work still running
* \[Claude Tag] Fixed email addresses in Claude's Slack replies rendering with a visible `mailto:` prefix; they now show as the plain, clickable address
* \[Claude Tag] Fixed Claude refusing to watch an Enterprise Grid channel shared with the whole organization when asked from another workspace in the grid
* \[Claude Tag] Fixed the Environment picker in Claude Tag admin settings showing a raw environment ID instead of the environment's name for archived or app-created environments
* \[Code Review] Fixed re-reviews occasionally leaving a fixed finding's thread open when the new review also filed a lower-severity note under it
* \[Code Review] Fixed rare reviews ending with "Code review encountered an error" when GitHub or an internal service failed transiently at launch; they now wait and retry

**2.1.273**

September 15, 2026

**Added**

* Added `x-claude-code-request-class`, `x-claude-code-agent-type`, `x-claude-code-prev-tool-durations`, `x-claude-code-compaction` and `x-claude-code-context-compacted` request headers for LLM gateways; opt in with `CLAUDE_CODE_GATEWAY_HINT_HEADERS=1`
* Added a notification when an MCP server disconnects mid-session and automatic reconnection gives up, pointing at `/mcp`
* Added forking a session started with `claude --remote-control` or `/remote-control` from the Claude app; the fork runs as a background session on your computer
* \[Claude Code on the web] Added a "Discard unsaved changes?" confirmation before the New routine page or the Edit routine dialog throws away a routine name, prompt or edit you typed

**Changed**

* Reverted a 2.1.268 change that checked Read and Edit deny rules on Bash lines the permission checker can't analyze (`eval`, `env -C`); commands like `time -p make build` prompt again instead of being denied
* Changed auto mode on Bedrock, Vertex and Foundry to use the local classifier by default for now; set `CLAUDE_CODE_AUTO_MODE_SERVER=1` to use the platform's server-side classifier
* Changed `OTEL_LOG_TOOL_DETAILS=1` to also include real agent, skill, plugin and MCP server names on cost and token metrics
* Changed sign-in with a Claude account to also request access to your claude.ai plugins
* Changed `/bug` and `/feedback` reports to include only model-behavior params (model, system prompt, tools) from the last API request, omitting request metadata and `CLAUDE_CODE_EXTRA_BODY` fields
* \[Claude Code on the web] Changed the admin "Share cloud sessions" setting to live under Data and privacy instead of the Claude Code page, where Data and privacy admins can also manage it
* \[Claude Code on the web] Removed the full-page desktop-app download screen that new users without a cloud environment saw on Mac and Windows; they now go straight to setup
* \[Claude Tag] Changed Claude to start watching related public channels on its own, such as an incident channel a conversation depends on, instead of only when asked

**17 improvements**

* Improved responsiveness in long sessions: hook progress and sub-agent activity no longer re-process the whole conversation on every update
* Improved the Artifact tool's error when a publish includes a file type artifacts don't serve: Claude is told which types are served and what to do instead, and the terminal shows one plain line
* Improved the Artifact tool's page read to state the capabilities and database rules the artifact service holds for the page, for anyone who can publish to it
* Improved artifact database writes: an update can now remove a single field instead of rewriting the whole document
* Improved artifact publishing: a publish whose connection drops after reaching claude.ai is now re-sent safely instead of failing or creating a duplicate version
* Improved the cloud-session GitHub error for an IP allow list, a suspended app installation or SAML single sign-on to show the cause instead of a generic install hint
* Improved `/autofix-pr`: when `gh pr view` fails it now shows gh's own error (sign-in, SAML, rate limit) instead of a generic exit-code line
* Improved `/autofix-pr` to say why GitHub webhook delivery couldn't be set up for the PR (for example, no linked GitHub account) instead of a generic warning
* Improved `/web-setup` errors: a refused GitHub token now lists the likely reasons and the fix, and a connection failure names a configured proxy or TLS certificate problem
* Improved the in-session SSL certificate and proxy connection errors to name the error code and what to fix, such as `NODE_EXTRA_CA_CERTS` for an untrusted corporate CA
* Improved the error when a cloud session can't be created because your Claude login expired or was revoked: it now tells you to run `/login`
* Improved the error shown when an MCP server's sign-in expires mid-session to say how to re-authenticate (`/mcp`)
* Windows: Improved the network-path permission check for UNC paths when a mapped network drive was added with `--add-dir`
* \[Claude Code on the web] Improved the routine detail page: menu and rename in the breadcrumb, the on/off switch and Run now at the top, and run history beside the routine's settings
* \[Claude Tag] Improved AWS connection failures: when a request can't be signed, such as a hostname with no region, Claude is told why and how to fix it instead of a bare error
* \[Code Review] Improved suggested fixes to say what the fix must keep working when other code depends on the behavior being changed
* \[Code Review] Improved review comments that point to a second affected location to state that location's issue in a full sentence instead of a cut-off stub

**35 bug fixes**

* Fixed Bash commands the permission checker cannot fully analyze skipping the prompt under `permissions.blockReadsOutsideWorkingDirectories`, and a subshell hiding a dangerous `rm` in bypass mode
* Fixed skills synced from claude.ai staying available after your organization turns Skills off; they now move to the recoverable trash
* Fixed `allowManagedMcpServersOnly`, `deniedMcpServers` and `disableClaudeAiConnectors` set via MDM or `managed-settings.json` being ignored when server-managed settings are also present
* Fixed 401/403 errors on Bedrock, Vertex and Foundry, and Claude apps gateway 403s, telling you to run `/login`; the message now names the credential to refresh or points to your gateway administrator
* Fixed `/login`, `/upgrade`, and `/extra-usage` discarding earlier thinking from the conversation, which forced a full prompt-cache rewrite on the next request
* Fixed auto mode stopping for approval when the Artifact tool uploads a file you attached to the chat in a cloud or Remote Control session
* Fixed a long-running session recreating a stub `.git/info/exclude` after the repository's `.git` directory was removed or moved away
* Fixed the main prompt dropping a `!` typed at the start while already in shell mode, so negated commands like `! grep …` can be typed
* Fixed Read on macOS refusing a dragged-in screenshot, or any file the system reports under a second path, with "symlink resolution changed after permission was checked"
* Fixed `permissions.blockReadsOutsideWorkingDirectories`: a memory directory chosen by a repository's settings is no longer loaded into the prompt, recalled, indexed, or used by memory extraction
* Fixed sub-agents and background agents being reported as failed, with their result never delivered, when the final streamed reply omitted token usage or carried no model id
* Fixed the context meter and auto-compact counting advisor-tool turns at roughly twice their real context size, which made auto-compact fire at about half the real window
* Fixed `/tui` refusing to restart because of an agent-team teammate that had already finished its work and was no longer shown in the agents panel
* Fixed saved scheduled tasks running in the wrong session after `.claude/scheduled_tasks.json` was copied into another folder, such as a new worktree
* Fixed SDK and `--output-format stream-json` output dropping a subagent's remaining messages and final report after it is moved to the background mid-run (e.g. by `CLAUDE_AUTO_BACKGROUND_TASKS`)
* Fixed `/install-github-app` reporting a SAML single sign-on block as "admin permissions required"
* Fixed Remote Control clients attached to a Claude Desktop, VS Code or JetBrains session being refused when they ask for the session's context window usage
* Fixed the spinner showing a doubled ellipsis ("……") on compaction status lines such as "Running PreCompact hooks…"
* Fixed a false-positive spinner tip suggesting the frontend-design plugin after reading or publishing Artifacts
* \[VSCode] Fixed "Report a problem" still appearing, and `/bug` / `/feedback` opening a report form, for organizations that have product feedback disabled
* \[VSCode] Fixed a red "Claude Code process exited with code 4294967295" banner appearing after completed turns on Windows
* \[Claude Code on the web] Fixed routines losing access to an organization connector, and still calling the old one, after an admin removed and re-added that connector
* \[Claude Code on the web] Fixed creating a self-hosted environment from organization settings occasionally failing with a server error and leaving a half-created environment behind
* \[Claude Tag] Fixed Claude going silent minutes after reinstalling the app when an Enterprise Grid was disconnected but one of its workspaces stayed connected
* \[Claude Tag] Fixed scheduled tasks set up in an organization-shared private Slack channel silently never posting; they now keep running in the thread they were created in
* \[Claude Tag] Fixed replying in an older Slack thread while Claude is mid-task sometimes restarting it from scratch and losing work it had not pushed yet
* \[Claude Tag] Fixed Claude occasionally dropping a message with an incorrect "couldn't find a Claude Code environment" notice right after your account token refreshed
* \[Claude Tag] Fixed AWS connections refusing region-less endpoints such as Budgets, Savings Plans, WAF Classic and Import/Export; Global Accelerator requests now sign correctly
* \[Claude Tag] Fixed OAuth client-credentials and JWT-bearer connections failing with providers that return a lowercase token type; requests now send the standard Bearer scheme
* \[Claude Tag] Fixed adding a channel manager being refused on Enterprise Grid shared channels, on channels where Claude hasn't been used yet, and on legacy private channels
* \[Claude Tag] Fixed the admin Memory page not listing Slack channels Claude set up on its own even when they had saved memory; admins can now open, edit and delete that memory
* \[Code Review] Fixed merging the base branch into a PR whose earlier review listed "Additional findings" triggering a full re-review; these pushes now get the lighter follow-up review
* \[Code Review] Fixed a whole REVIEW.md being ignored because of an @-mention, a code span wrapped across lines, or a backticked HTML tag; only lines linking to changed files are withheld
* \[Code Review] Fixed `/ultrareview --post` so a retry after a GitHub error posts the findings comment exactly once instead of never or twice; the comment now names the reviewed commit
* \[Code Review] Fixed empty or content-identical pushes being re-reviewed on GitHub repositories whose owner or name contains a capital letter; these pushes are now skipped

**2.1.272**

September 15, 2026

* Bug fixes and reliability improvements

**2.1.271**

September 14, 2026

**Added**

* Added fast mode in Claude Code Remote sessions (cloud and self-hosted runners): the host's fast-mode setting or `/fast` typed in the session applies where your organization allows it
* Added mouse support to the `/config` panel in fullscreen mode: the wheel scrolls the settings list, a click on a setting's value changes it, and the row under the pointer is highlighted
* Added `claude self-hosted-runner --drain-marker-file <path>`: when that file exists at a SIGTERM drain, the runner reports its exit to the server as a host drain (telemetry only)
* Added per-command `allowed_domains` to Bash, PowerShell and Monitor in auto mode with sandboxing: the hosts a command needs are reviewed with it and opened for it alone; other hosts are refused
* Added `omitClaudeMd` to agent frontmatter and `--agents` JSON, letting custom and plugin subagents run without user, project and local CLAUDE.md files; managed policy files still load
* Added `--accept-command <sha256>` to `claude plugin install` and `claude plugin update` to accept exactly the command a previous `--json` run displayed, instead of `-y`
* Added support for a `multiplier` above 1, up to 10, in the `modelPricing` managed setting and the Claude apps gateway `pricing` block, for marked-up internal chargeback rates
* Added a spinner tip pointing Bedrock, Vertex AI, Foundry and LLM gateway users to the Claude desktop app; the claude.ai desktop app tip now suggests `/desktop`, which offers to download the app
* \[VSCode] Added an Attach Open File setting that, when turned off, stops the open file from being added to messages; selected text is still attached
* \[Claude Code on the web] Added a Custom network access option to the Cloud environments editor in admin settings, with the same allowed-domains list the environment dialog on claude.ai/code offers

**Changed**

* Changed auto mode so that a skill's or slash command's inline `!` shell commands follow default-mode permission rules instead of the classifier; a command no rule decides runs as a reviewed tool call
* Changed auto mode so a subagent reports back to its caller through a dedicated hand-back call that the safety classifier reviews, instead of its last message being reviewed after the fact
* Changed Monitor watches to always have a deadline (at most 30 minutes; 10 in single-prompt `-p` runs) and notify Claude to re-arm, replacing the no-timeout `persistent` option
* Changed the IDE selection indicator in the prompt to a `[⧉ …]` pill that wraps with the text instead of squeezing multi-line prompts; delete it with Backspace to leave the selection out
* Changed the default dynamic workflow size to small on Pro plans and lowered the medium size guideline from 15 to 10 agents
* Changed Claude apps gateway, Bedrock, Vertex AI, and Foundry sessions so that they no longer refresh a leftover claude.ai login that the session does not use
* Updated the bundled `claude-api` skill to enable `eager_input_streaming` on streaming custom tools, and to start deliverable-shaped Managed Agents work with `user.define_outcome`
* \[VSCode] Changed the on state of toggle switches from Claude orange to the editor theme's button color
* \[Claude Code on the web] Changed the Routines page on claude.ai/code to a new layout with Yours and Templates tabs and two-column routine cards that show run status, and removed its calendar view

**18 improvements**

* Improved terminal rendering performance: large diffs and long transcripts render faster, with fewer slow frames
* Improved startup time slightly by skipping a redundant validation of built-in model data on every launch
* Improved hook feedback: while a SessionStart, UserPromptSubmit, PreToolUse or SessionEnd hook runs, the spinner says so with elapsed time, and Esc cancels a prompt waiting on a SessionStart hook
* Improved the spinner status during long thinking: it now reads "deep in thought" after 45s, and shows "picking the thought back up" while recovering from the output-token limit
* Improved dynamic workflows to pause when you hit your usage limit and continue automatically when it resets, instead of dropping the affected agents
* Improved Remote Control to leave fewer empty sessions on claude.ai when setup fails on a flaky network
* Improved the Claude in Chrome message in cloud sessions when the browser can't be reached: it now says the computer may be asleep before it suggests an install
* Improved `claude mcp serve`: a running tool call now sends a progress update every 30 seconds, so clients show it is still running and idle timeouts don't abort a long command that prints nothing
* Improved Foundry and Claude Platform on AWS sessions: an `alwaysLoad` MCP server that finishes connecting mid-conversation is usable on the next turn without a tool-search round trip
* Improved Markdown files published as artifacts: they now render as styled document pages (title header, document typography, syntax-highlighted code)
* Improved Artifact tool publish errors: a publish with no file now says to write the page to a file first, and an unsupported file type is reported before a missing favicon
* Improved the Artifact tool's error when a page declares a capability its contract version lacks: it now lists every supported capability and notes when a newer contract version has it
* Improved artifact watching: a session can now watch up to 10 published artifacts at once for republishes made elsewhere, up from 5
* Improved PDF @-mentions to say "page count unknown" instead of a page count guessed from the file size when pdfinfo cannot count the pages
* Improved `/mobile` to show a single QR code for claude.ai/mobile, which opens the right app store for your phone
* \[VSCode] Improved the Hooks dialog: a save refused because of the settings file itself now opens a popup with an "Open settings file" button and the reason behind "Copy error"
* \[Claude Code on the web] Improved the Cloud environments admin page: it shows the default environment for Claude Tag and Claude Code, with a link to change it, and marks the recommended kind to create
* \[Claude Tag] Improved the Environment picker in Claude Tag admin settings: options are labeled Anthropic-hosted or self-hosted, with links to edit that environment or create one

**59 bug fixes**

* Fixed a cached organization policy being reused after switching accounts, organizations, or API keys, and the policy not refreshing until the hourly check when the credential changes mid-session
* Fixed the tool and command lists not updating when the organization policy finishes loading after startup or changes mid-session
* Fixed an enterprise `managed-mcp.json` that can't be read or parsed being ignored: it now keeps exclusive MCP control (user, project and plugin servers don't load) and warns at startup
* Fixed org policy being fetched through, and rejected by, third-party local proxies set via `ANTHROPIC_UNIX_SOCKET`; they are again treated like other custom gateways, including for Remote Control
* Fixed cloud sessions rejecting every subagent tool call ("updatedInput … failed schema validation") when a workflow or agent approval was applied after the session's worker restarted
* Fixed `/fast off` answering "Fast mode unavailable" instead of turning fast mode off when the organization has fast mode disabled
* Fixed sessions started with `CLAUDE_CODE_SKIP_FAST_MODE_ORG_CHECK` re-sending fast requests every turn after the API rejected fast mode; the rejection now stands and its reason is shown
* Fixed fast mode under `CLAUDE_CODE_RETRY_WATCHDOG` failing the turn on a usage-credits limit, or retrying an overload at fast speed, instead of falling back to standard speed
* Fixed Bash permission checks missing the file that `fmt`, `column` and similar commands read when it follows an option the checker doesn't recognize
* Fixed Bash permission checks skipping files a wildcard expands to when the wildcard sits in a command's pattern or option value (for example `grep -v dir/* file`)
* Fixed Bash permission checks so that shell variable declaration flags cannot misrepresent the command being run
* Fixed Bash commands with two directory changes, a subshell, or a `cd`+`git` chain skipping the prompt under `permissions.blockReadsOutsideWorkingDirectories` in bypass and auto mode
* Fixed a stale `.git/config.lock` breaking `git checkout -b`, `git push -u` and `git config` for the rest of a session after a sandboxed command failed to start (Linux)
* Fixed settings file changes made outside the session going unnoticed on macOS machines whose system file-event service is saturated; the watcher now falls back to polling
* Fixed resumed `claude -p` sessions whose tools all come from MCP servers failing with "At least one tool must have defer_loading=false"
* Fixed turns failing with "API returned an empty or malformed response" when an LLM gateway returns the non-streaming reply as `text/plain`
* Fixed sustained high CPU usage and repeated tool-list requests when an MCP server sends `list_changed` notifications in a tight loop
* Fixed MCP OAuth mishandling client registrations: denying consent forced a new one, one for another redirect URI was reused, and a concurrent write could delete a valid one or keep a mismatched one
* Fixed tool search returning no match when Claude selects an MCP tool by its bare name instead of its full `mcp__server__tool` name
* Fixed Ctrl+O cancelling pending MCP server reconnects, and `/mcp` sent from Remote Control failing while the transcript view is open
* Fixed the Claude in Chrome prompt telling the model to load tools through ToolSearch when ToolSearch is unavailable
* Fixed cross-session messages held by the receiving session's permission-mode policy leaving no trace: headless senders now get a delivery notice, and `SendMessage` results no longer imply it was read
* Fixed Claude starting a second copy of a background command (such as a watch task or dev server) that was still running after the conversation was compacted
* Fixed `/model` warning about losing the conversation cache when switching back to the model the conversation actually ran on
* Fixed `/reload-skills` reporting a skill count that disagreed with the slash menu after `/cd`
* Fixed `/resume` and `/continue` showing only 1-2 sessions in fullscreen mode on short terminals
* Fixed `/resume` and `/teleport` keeping the previous conversation's file-read tracking, so Claude could edit files the resumed conversation had never read
* Fixed `--resume` dropping the 1M context window (`[1m]`) when the resumed session's model family differs from the configured default model
* Fixed artifacts attached with `/artifacts` disappearing from the session after `--resume`
* Fixed background sessions (`claude --bg`, `claude agents`) not watching the artifacts they publish for republishes made elsewhere
* Fixed custom agents, slash commands and output styles beyond the first not loading from a virtual drive that reports inode 0, such as an encrypted vault mounted as a Windows drive
* Fixed self-hosted runner sessions silently losing all host config (settings, skills, plugins, MCP servers) when the host config directory exceeds 64 MiB; added `--host-config-snapshot disk|memory`
* Fixed skills synced from claude.ai staying on disk indefinitely after signing out; copies not refreshed within `cleanupPeriodDays` now move to the recoverable trash at the next launch
* Fixed spinner tips suggesting commands that aren't available for your account type or are disabled in your session
* Fixed the `/add-dir` path input: the left and right arrow keys now move the cursor, and Enter adds only the typed path instead of also adding the highlighted completion
* Fixed text fields outside the main prompt moving a leading `!` to the end of what you typed (`!foo` came out as `foo!`)
* Fixed the interactive `/hooks` menu crashing when a hook matcher is named after an inherited object property such as `__proto__` or `constructor`
* Fixed a fullscreen rendering glitch where text kept a stale background color after the box around it lost its background
* Fixed Delete in st and Alt+arrow keys in rxvt-unicode not working in attached background sessions
* Fixed the terminal's replies to capability queries (`^[[?1;2c`) appearing at the shell prompt or in an editor when Claude Code exits, is suspended, or opens an editor right after starting
* \[VSCode] Fixed the Hooks and Permission rules dialogs reporting a save that landed as failed, and the Hooks dialog going blank under a plugin-only policy lock or showing color codes in save errors
* \[VSCode] Fixed Hooks dialog saves: no duplicate hook on replace, a header name retyped in other capitals keeps its secret, and settings.local.json is gitignored before the save returns
* \[VSCode] Fixed session history showing only the current session when the workspace is on a Windows mapped network drive or SUBST drive
* \[VSCode] Fixed the session list's Active filter hiding open idle sessions when Open is also checked in the filter menu
* \[VSCode] Fixed a new chat switching back to the previous chat when the session list refreshed
* \[VSCode] Fixed open tabs and the side bar keeping the old config folder until a window reload after `CLAUDE_CONFIG_DIR` changed in the `environmentVariables` setting
* \[VSCode] Fixed console windows flashing on Windows when the extension runs background commands such as git, ripgrep, and the sign-in status check
* \[VSCode] Fixed the prompt cache clock's hover text appearing only after a delay, and the auto-compact icon showing the browser's own tooltip beside its popup
* \[Claude Code on the web] Fixed a cloud session sometimes taking about ten minutes to respond after its process exited while the session still looked live; sending a message now restarts it right away
* \[Claude Tag] Fixed Claude in a channel where it stays active losing its working context about once an hour when the conversation is mostly in threads; thread activity now keeps it from being reset
* \[Claude Tag] Fixed a thread that asked Claude to watch a pull request no longer hearing about CI failures, comments and reviews after Claude was restarted in that thread
* \[Claude Tag] Fixed deleting the first message of a thread Claude had already replied in not ending Claude's work there; it now stops, as it did when a message with no replies was deleted
* \[Claude Tag] Fixed Claude holding back a post because of an earlier instruction addressed to a different bot or assistant; only instructions addressed to Claude bind it, and it asks when unsure
* \[Claude Tag] Fixed the reply-mode card Claude posts on joining a busy channel saying it "sees a lot of automated posts" when the channel is only chatty or large; the card now names the real reason
* \[Code Review] Fixed a pull request in a repository reviewed once per PR sometimes getting no review when a commit arrived while its review was waiting to start; it now reviews the requested commit
* \[Code Review] Fixed Code Review occasionally posting the same findings two or three times when GitHub reported an error for a review it had in fact created
* \[Code Review] Fixed follow-up reviews re-posting a security finding a person had already resolved when a later push moved the lines it was anchored to
* \[Code Review] Fixed reopening a finished /ultrareview cloud session in the Claude app starting the whole review over again unprompted
* Windows: Fixed PowerShell commands failing with "Exit code 1" and no output when the session's temp output path reaches 260 characters

**2.1.270**

September 12, 2026

* Fixed read-only git commands in Bash unexpectedly asking for permission after a session had been running for a while (regression in 2.1.269)

**2.1.269**

September 11, 2026

**Added**

* Added `claude plugin eval`: run a plugin's eval suite against Claude Code and get scored, reproducible results (JSON + HTML report); see `claude plugin eval --help`
* Added `/output-style [name]` to list and switch output styles, including over Remote Control and in cloud and other headless sessions
* Added a diff of the files a Bash command changed to the Bash tool result when the Bash tool handles file edits (setting `bashEditDiffEnabled`)
* Added `OTEL_METRICS_INCLUDE_REPOSITORY` to tag OpenTelemetry metrics and events with `vcs.*` repository attributes; commit events get `vcs.ref.head.*` with `OTEL_LOG_TOOL_DETAILS`
* Added `CLAUDE_CODE_GATEWAY_MODEL_DISCOVERY_TIMEOUT_MS` to extend the LLM gateway `/v1/models` discovery timeout (default 3s)
* Added a spinner tip suggesting `/focus` for a view with just your prompt, a one-line work summary, and the response
* Added `CLAUDE_CODE_WORKFLOW_MAX_CONCURRENT_AGENTS` (1–256) to raise the Workflow tool's per-run concurrent agent limit for inference-bound fan-outs
* \[VSCode] Added an agent map: an "N agents" footer pill opens a map of the session's sub-agents with per-agent cards, Stop agent, and read-only transcripts
* \[VSCode] Added a Hooks dialog to the command menu for viewing hooks and adding, editing, or removing them in user, project, and local settings; managed, plugin, and session hooks stay read-only
* \[VSCode] Added live progress rows for running subagents under the tool-call groups in Focus view
* \[VSCode] Added a Permission rules dialog that lists permission rules and adds or removes them in user, project, and local settings; startup-option, session-only, and managed rules stay read-only
* \[VSCode] Added a Cancel button to the Switch account screen that returns to your session as the current account
* \[Claude Code on the web] Added taking back a queued message in a cloud session before Claude reads it: remove it from the queue, or press Esc or Up, and the text returns to the message box
* \[Claude Tag] Added a confirmation dialog before Connect all or Disconnect on a GitHub installation in admin settings, to guard against accidental organization-wide changes

**Changed**

* Changed `/ultrareview --post` to post the PR comment directly when the findings arrive and print the comment link, instead of starting a second cloud session to post it
* Changed artifact database reads that save into the session scratchpad so they no longer stop for working-folder approval
* Changed skills synced from claude.ai in cloud sessions to be named `anthropic-skills:<name>`, matching Claude Desktop; the bare name still works when nothing else uses it
* \[VSCode] Changed the current-file chip in the message box: an X now removes it, replacing the Hide toggle
* \[VSCode] Removed the Claude Code items from a session tab's right-click menu and the editor title bar's "..." menu; they could not act on the tab the menu was opened on
* \[Claude Code on the web] Changed the Cloud environments admin page to list every environment instead of capping each table at five rows behind a Show more control that could be unreachable
* \[Claude Code on the web] Changed claude.ai/code for Free-plan users to open the plans page with a path to upgrade, instead of a "Disabled by org admin" page with no way forward

**11 improvements**

* Improved the `/diff` panel to open fully rendered in one step instead of showing a loading state first
* Improved prompt suggestion filtering for Japanese, Chinese and Korean text: mixed-script and single-word suggestions are kept, and meta or evaluative text is dropped as it is for English
* Improved the Skill tool's "Unknown skill" error to name the plugin skill's full name when a bare name matches exactly one plugin skill
* Improved keyboard support over SSH and in unrecognized terminals: terminals that answer the kitty keyboard query (such as foot and Alacritty 0.16+) now get Shift+Enter and Ctrl+Shift shortcuts
* Improved responsiveness in long sessions: transcript updates no longer re-process the whole conversation to build the collapsed tool-use summaries
* Improved first-party sessions with telemetry disabled: an `alwaysLoad` MCP server that finishes connecting mid-conversation is usable on the next turn without a tool-search round trip
* \[VSCode] Improved documents and messages written for someone other than the user: Claude now writes them for that audience and names it at the top of its reply
* \[VSCode] Improved screen reader and keyboard accessibility in the slash-command menu, @-mention menu, output-style picker, Send/Stop button, permission and question cards, and onboarding checklist
* \[Claude Tag] Improved load time of the admin settings page and its Slack channel picker, most noticeably for organizations with many channels or several connected workspaces
* \[Claude Tag] Improved scheduled routines in Slack channels: a routine run can now reply in an existing thread instead of always posting a new top-level channel message
* \[Claude Tag] Improved the timestamp on Claude's live progress checklists to show each reader's local time and how long ago it was updated, instead of a fixed UTC time

**66 bug fixes**

* Fixed the prompt cache being partially invalidated on the turn after a response was cut off at the output-token limit and automatically resumed
* Fixed a case where resuming a session after interrupting Claude mid-thought could change how earlier context was re-sent, hurting prompt-cache reuse
* Fixed F1/F2/F4 not working in kitty-protocol terminals and Delete in st, Alt+arrows acting as Escape in rxvt-unicode, and Shift+punctuation typing the unshifted key in WezTerm (regression in 2.1.247)
* Fixed remote and headless sessions reporting "waiting for your input" while background agents were still running (set `CLAUDE_CODE_BG_TASKS_REPORT_RUNNING=0` to restore the old behavior)
* Fixed the terminal's replies to capability queries (`^[[?1;2c`) appearing as stray text at startup in some terminals
* Fixed rows at the top or bottom of the transcript going blank in fullscreen after resizing the terminal
* Fixed a deny or ask permission rule starting with `!` applying beyond the settings source that wrote it; such a rule now applies only within its own source, and a bare `!` negation is ignored
* Fixed the git status Claude is told after a compaction: it is now the current status, not the one from the start of the session
* Fixed synced plugin MCP servers not connecting when a remote session resumes
* Fixed resumed headless sessions losing a turn's replies when the model was switched or a request was retried mid-turn
* Fixed terminal escape codes, line breaks and oversized text from a background task's on-disk record reaching the task list and task notifications when work is resumed
* Fixed CMYK JPEG images failing to attach with "cannot decode"; they are now converted and resized like other JPEGs
* Fixed the managed settings approval dialog not naming the collector for a gRPC telemetry endpoint set without a scheme
* Fixed plugin `headersHelper` consent prompts showing a URL path that could be misread as a different host
* Fixed plugin errors showing `[redacted URL]` in place of a relative Windows path with a folder name that starts with `@`
* Fixed missing cursor in the permission-rule, auto-mode-rule, add-directory, session-rename and feedback-review text fields when the terminal's native cursor is enabled
* Fixed repeated clicks on a `/fork` receipt, each under a second apart, never backgrounding the session right away while it waited for the current tool to finish
* Fixed plugin LSP servers that reject `shutdown` params (e.g. rust-analyzer) being left running at session end; `exit` is now sent even if `shutdown` fails
* Fixed the attribution reminder overriding a CLAUDE.md or memory rule against commit and pull request attribution; lines set by managed settings still apply
* Fixed prompt suggestions being dropped for text in Japanese, Chinese, Thai and other languages written without spaces between words
* Fixed synchronized output being assumed from the terminal's name in GNOME Terminal and Konsole versions that do not support it
* Fixed `permission_denials` in `--output-format stream-json` results omitting Read, Edit and Write calls blocked by a path-scoped deny rule
* Fixed sessions run through the SDK or the desktop app showing an unknown status in other sessions' agent list
* Fixed `/insights` failing on Bedrock, Vertex, Foundry, and gateway deployments whose account can't reach the default Opus model by using the session model there instead
* Fixed organization policy limits not loading for the session when another Claude Code process refreshed the login at the same moment
* Fixed Claude Desktop sessions using Bedrock, Vertex, or a gateway not getting the contextual "what Claude needs" turn-end notification text
* Fixed MCP servers reconnecting when an updated config only changed the order of the server URL's query parameters
* Fixed the prompt box's top border splitting into extra lines when viewing a background agent whose name or description has line breaks or is wider than the terminal
* Fixed sessions getting permanently stuck on "Prompt is too long" when auto-compaction had no complete earlier exchange to summarize (mostly Agent SDK sessions with very large prompts)
* Fixed `/goal` runs silently stalling after API errors, network drops, or token limits: the goal now retries with backoff, or pauses and says why, including until a usage limit resets
* Fixed prompt cache misses in cloud sessions by waiting briefly for server configuration before the first request
* Fixed `/btw` answers that contained made-up tool calls and output: the side question is now told not to write them, and any that appear are flagged as not executed
* Fixed `CLAUDE_CODE_RESUME_INTERRUPTED_TURN` re-running a turn that had failed with an API error over 6 hours earlier, or longer ago than `CLAUDE_CODE_RESUME_INTERRUPTED_TURN_MAX_AGE_MS` when set
* Fixed organization plugins enabled through managed settings not loading in headless sessions and on Claude Desktop (once Desktop bundles this CLI version); they load from the next session
* Fixed plugin archives extracted for a session being readable by other local users, extracted files keeping world-writable bits from the archive, and stale files surviving re-extraction
* Fixed `Edit()` deny rules and the write-path check not applying to the file a Bash `tee` command writes; a `Bash(tee:*)` allow rule no longer covers destinations outside the working directories
* Fixed stray characters like `22c`, or a terminal's color or version reply, being typed into the prompt at startup over slow connections (ssh, browser terminals)
* Fixed the terminal's block cursor showing under the interface in rxvt-unicode after leaving or re-entering fullscreen
* Fixed the cursor block staying visible after returning from an external editor in fullscreen mode on rxvt-unicode
* Fixed the interface being drawn twice after returning from an external editor (Ctrl+G) outside fullscreen mode
* Fixed the interface being drawn twice in Konsole after returning from an external editor
* Windows: Fixed PowerShell tool commands sent to the background stopping when Claude Code exits
* \[VSCode] Fixed Focus view showing a turn started by a delivered plain-text prompt, such as a scheduled task's, as part of the previous turn
* \[VSCode] Fixed the footer's prompt cache clock hiding its minutes when the panel is narrow
* \[VSCode] Fixed the session list keeping sessions from the default folder when `CLAUDE_CONFIG_DIR` is set in a settings file or the `environmentVariables` setting
* \[VSCode] Fixed a plan preview that finished loading late sometimes hiding its comment box or showing an older plan
* \[VSCode] Fixed a plan preview accepting comments that went nowhere after its Claude tab closed
* \[VSCode] Fixed the prompt cache clock and reopen notice for a session compacted after its last reply and then closed, which now reads as cold when reopened
* \[VSCode] Fixed a session renamed in the extension while Remote Control is on keeping its old name on claude.ai/code
* \[VSCode] Fixed the "Enable Remote Control for all sessions" toggle keeping its last position after the setting was reset to default from a terminal
* \[VSCode] Fixed restored Claude tabs not counting as open in the session list after a window reload until clicked, and their row opening a second tab
* \[VSCode] Fixed Switch account making a tab forget its dismissed usage-limit warnings when you sign back in as the same account
* \[VSCode] Fixed a session rename being replaced by the generated name after a window reload when the session was renamed during a long turn
* \[VSCode] Fixed the sidebar usage meter keeping a stale per-model weekly limit row after the account loses that limit
* \[VSCode] Fixed a rare case where an @-mention sent with the keyboard shortcut while a new chat view was still starting could be inserted into the input long after the keystroke
* \[VSCode] Fixed the session list jumping down when the Account & usage header appeared a moment after opening the Claude side bar
* \[Claude Code on the web] Fixed `/model default` in a cloud session leaving every later message failing in organizations that restrict which models Claude Code can use
* \[Claude Code on the web] Fixed one-off scheduled routines occasionally running a second time after a transient server error
* \[Claude Code on the web] Fixed routine runs that use subagents sometimes being treated as finished too early, which could skip the retry after a real failure or start a duplicate run
* \[Claude Code on the web] Fixed file links in cloud session transcripts opening a GitHub 404 when Claude was working from a subfolder of the repository
* \[Claude Tag] Fixed threads occasionally going silent after a failed turn because the failure notice was dropped when Slack briefly rate-limited it; the notice is now retried
* \[Claude Tag] Fixed Claude accepting a switch to a model your organization hasn't enabled and then quietly answering with a fallback model; it now declines and says an admin can enable it
* \[Claude Tag] Fixed a table posting as raw pipe text when Claude attached files to the same message; the table now posts as a normal reply and the files follow with a plain caption
* \[Claude Tag] Fixed `@Claude !restart` at the top level of a channel where Claude isn't active starting an unrelated conversation; it now privately says there is nothing to restart
* \[Claude Tag] Fixed plugin rows in Slack access settings showing an unlabeled raw ID with no way to turn the plugin off; they now show its name and link to the bundle that manages it
* \[Claude Tag] Fixed the shared-session banner and Share dialog on sessions started from Slack claiming the whole organization could open the link; they now name the Slack channel's audience

**2.1.268**

September 10, 2026

**Added**

* Added to the Claude apps gateway: with `pricing:` set in `gateway.yaml`, signed-in Claude Code clients receive the same rates through managed settings, so `/cost` and telemetry match the spend meter
* Added a startup warning for gateways when `access_control.allow_cidrs` is empty, and a one-time warning the first time a request arrives from a public address
* Added the `gatewayInternalNetworks` managed setting, letting administrators allow `/login` to a Claude apps gateway on their organization's own public IPv4 block
* Added `claude self-hosted-runner --remove-session-state` (default off): delete each session's per-session directories under `<base-dir>/_sessions/` when the session ends
* Added `configDirectory` to the output of `claude auth status --json`
* Added `--json` to `claude plugin install`, `uninstall`, `update`, `enable` and `disable`, and `errorDetails`/`noteDetails` to each row of `claude plugin list --json`
* Added browser-tab icons for published artifacts, chosen by Claude to match each page
* \[VSCode] Added Left and Right arrow keys to change where an always-allow permission rule is saved, for keyboard and screen reader users
* \[VSCode] Added a "Claude Code: Focus last message" command that moves keyboard focus to the newest message in the conversation, for keyboard and screen reader users
* \[Claude Tag] Added a link from a Slack channel's configure page back to the organization's Claude in Slack admin settings
* \[Code Review] Added a note under the still-open findings list in follow-up reviews: resolving a finding's thread, not just replying to it, stops later reviews from counting it as open

**Changed**

* Changed the system prompt on Bedrock, Vertex and Foundry to deliver environment, model and settings details as attachments, matching first-party sessions
* Changed Bedrock, Vertex and Foundry sessions to keep the tool list byte-stable across a conversation (late-connecting tools load deferred instead of rewriting it), matching first-party sessions
* Changed the task-tracking tools (TaskCreate/Get/Update/List, TodoWrite) to be offered only on Claude 3.x, Opus 4.0–4.7, Sonnet 4.0–4.6, Haiku 4.5; set `CLAUDE_CODE_ENABLE_TODO_TOOLS=1` elsewhere
* Changed the artifact data-edit permission prompt in the terminal to a card that shows the document count and who can open the artifact
* Changed local Cowork sessions set to skip all approvals: the Artifact tool now refuses a local file outside the session's folders, or behind a symlink, instead of reading it without asking
* Changed plain `WebFetch` deny and ask rules to no longer apply to Artifact tool reads and updates; use an `Artifact` rule (or `WebFetch(domain:claude.ai)`) to block or gate them
* Changed the "N MCP servers need authentication" startup notice to announce each server once instead of at every launch
* \[VSCode] Changed the Manage plugins dialog to apply installs, enables, disables and uninstalls to open sessions without a restart
* \[VSCode] Changed some artifact permission prompts to omit the "don't ask again" choice, matching the terminal
* \[Claude Tag] Changed memory in public channels: each channel now keeps its own notes, and Claude no longer recalls notes it saved in other public channels; workspace notes stay shared

**16 improvements**

* Improved fullscreen mode: adding or removing a prompt line (Shift+Enter) now repaints as fast as typing a character instead of re-rendering the visible transcript
* Improved `--continue` / `--resume`: the conversation appears immediately instead of waiting for SessionStart hooks, and the first message no longer re-reads the whole transcript
* Improved responsiveness during tool-heavy turns by no longer redrawing the transcript for a hidden per-tool-batch reminder
* Improved startup time in projects with `.claude/workflows/` scripts: listing them no longer parses each script
* Improved auto mode denials: the message Claude receives now names the rule that blocked the action and asks Claude to try a safer method and finish unrelated work before stopping to ask you
* Improved Claude in Chrome: long page reads now stay inline instead of being saved to a file and read back
* Improved the MEMORY.md truncation warning to say how many lines were cut and where the cut starts
* Improved the terminal permission prompt for artifacts: it now leads with the ask's question
* Improved the prompt footer: an editor or `/diff` selection now shows inside the prompt input, and fullscreen mode shows Remote Control status in the header instead of the footer
* Improved the "Usage credits required for 1M context" message to say that usage credits turned on mid-session take effect after restarting Claude Code
* Improved `/plugin`: installing, enabling or disabling a plugin now takes effect when you close the menu; `/reload-plugins` is no longer needed afterwards
* \[Claude Code on the web] Improved routine creation from a conversation: when the new routine has no connectors, Claude now says so and how to add them instead of only confirming it
* \[Claude Tag] Improved how Claude explains a blocked action: it now says whether a permission check, its own decision to confirm first, or missing access stopped it
* \[Claude Tag] Improved reply speed: Claude now runs several read-only lookups (searching Slack, reading a thread, finding people) at once instead of one after another
* \[Claude Tag] Improved formatting of comparisons: sentence-length comparisons now come as lists instead of wide tables that scroll sideways, and long table cells wrap
* \[Claude Tag] Improved the message shown when your Claude account is in a different organization than the Slack workspace: it now explains how to connect the workspace to your org

**59 bug fixes**

* Fixed every turn failing with HTTP 400 on third-party Anthropic-compatible endpoints (`ANTHROPIC_BASE_URL`) since 2.1.265: a regex in the Artifact tool's input schema that those endpoints reject
* Fixed WebFetch hanging indefinitely on a server that keeps the response open without finishing; a fetch now fails after 300 seconds. Set `CLAUDE_CODE_WEBFETCH_DEADLINE_MS` to override the deadline (0 turns it off)
* Fixed a respawned in-process teammate picking up tools or a system prompt from a same-named agent file in a folder you have not trusted
* Fixed sustained high CPU usage: a busy loop in long-running idle sessions no longer pins a CPU core, and rapid terminal focus reports during a session recap no longer keep the CPU high
* Fixed Claude sometimes replying "your message came through empty" after an MCP tool call
* Fixed deny and ask permission rules on symlinked directories (`/etc`, `/tmp`, `/var` on macOS; `/bin` on Linux) not applying when a path was given by its real location, and Bash commands ignoring deny rules written on a symlinked path spelling
* Fixed a case where a Read or Edit deny rule did not apply when an `env -C`, `eval` or similar command the permission checker cannot analyze was on the same line
* Fixed plugin and marketplace errors showing a token or password from a git source URL
* Fixed `/mcp` and `/plugin` server details, `claude mcp list`/`get`, and MCP login errors showing secrets resolved from `${VAR}` placeholders in MCP configs
* Fixed prompt caching and extended thinking breaking mid-session for SDK sessions using `excludeDynamicSections`: the first message is no longer re-rendered each request
* Fixed entitled users being told a model is restricted after restart or in the Desktop Code tab when a cached model-access denial was stale
* Fixed a running session silently switching to the organization's default model when another Claude Code process refreshed a stale model-access entry
* Fixed long-context 429s on Fable models showing the usage-credits consent prompt instead of the 1M-context message on Pro and Team plans
* Fixed workload identity federation via a profile (as claude-code-action configures it): processes sharing the profile could fail mid-run with `401 … jti reused`
* Fixed MCP server OAuth sign-in failing with "No available ports for OAuth redirect" when the local callback port range can't be bound
* Fixed the conversation summary produced by `/compact` and auto-compact mangling text that contained `$` sequences
* Fixed resuming a conversation that ended with `/compact`: its restored-file notes now load in the same order on every resume
* Fixed SDK prompt suggestions, side questions and `/rename` sending the conversation from before a compaction
* Fixed `@` file and `/` command suggestions not appearing after recalling a previous prompt with the up arrow and editing it
* Fixed `claude agents`: pressing ← again at a natural pace to go back to the agent list no longer gets ignored until you pause for over a second
* Fixed `claude agents` session delete getting stuck when a worktree can't be removed: the message names the cause and next step, and for a git worktree ctrl+x again deletes the directory anyway
* Fixed background agent and workflow rows in the agents panel expanding to many lines when their text contained line breaks
* Fixed Claude in Slack sessions losing their Slack tools when org managed settings set an MCP allowlist
* Fixed Claude in Chrome asking to allow the host "https" when a navigation URL had a scheme but a host that could not be parsed
* Fixed the spinner wrapping onto several lines when the current task's label is long; the label and the "Next:" task line now stay within one terminal row
* Fixed the `/bug` and `/feedback` description field showing no cursor when the terminal's native cursor is enabled
* Fixed Remote Control sessions served by `claude remote-control` showing a generated name instead of their session title in `ListAgents`
* Fixed `claude plugin validate` rejecting plugin paths whose directory name begins with two dots, which the plugin loader accepts
* Fixed plugins silently skipping a default monitors file or root SKILL.md that could not be checked
* Fixed WebFetch's error for localhost and other dotless hostnames to explain why the URL is refused and suggest curl
* Fixed PermissionRequest hooks not firing in `--print` mode
* Fixed policy-helper warnings not printing on headless (`-p`) runs
* Fixed `/resume` listing a `/fork` background session under its parent's name instead of its own `⑂` fork name
* Fixed `/remote-control` and other claude.ai-gated commands to suggest `/login` when signed out instead of showing a Claude for Enterprise migration message
* Fixed `CLAUDE_CODE_SESSIONEND_HOOKS_TIMEOUT_MS` not extending SessionEnd hooks that have no per-hook `timeout` (they were still cancelled after 1.5 seconds)
* Fixed `/autofix-pr` and other cloud-session commands saying to retry or install the Claude GitHub App when no GitHub account is connected; they now point to `/web-setup` or the web connect page
* Fixed cloud-session commands such as `/teleport` and `/remote-env` to explain when an organization policy turns them off, instead of answering "Unknown command"
* Fixed Bash sandbox instructions over-stating confinement: no unenforced path lists when filesystem isolation is off, and strict mode no longer claims commands can never run unsandboxed
* \[VSCode] Fixed the session list, settings toggles, and chat tabs when `CLAUDE_CONFIG_DIR` is set in a settings file or the `environmentVariables` setting
* \[VSCode] Fixed the model pill, model picker and command menu going blank in open tabs for a few seconds after a login, logout or account switch
* \[VSCode] Fixed Auto disappearing from the mode picker in new-tab or just-reloaded conversations when a project or local setting overrides the model named in `~/.claude/settings.json`
* \[VSCode] Fixed session names reverting to the last prompt after a window reload when a SessionStart hook is configured
* \[VSCode] Fixed the footer's model pill and Remote Control pill waiting for the new tab's Claude process to start when another tab in the window is already up
* \[VSCode] Fixed a second Claude process running through its full startup when a session tab's launch arrived more than half a second after its config read
* \[VSCode] Fixed resuming a session from the session list ignoring `claudeCode.preferredLocation: "sidebar"` (it always opened a panel), and programmatic opens resetting that setting to "panel"
* \[VSCode] Fixed Windows issues: the WSL install prompt no longer appears on machines without WSL installed, and IDE diagnostics are now returned correctly for Windows files when WSL is installed
* \[VSCode] Fixed the custom style builder saving a User level style in a folder the CLI does not read when `CLAUDE_CONFIG_DIR` is set through settings
* \[Claude Code on the web] Fixed cloud sessions running longer than about six hours silently losing files saved to persisted session folders; saves now persist for up to a day
* \[Claude Code on the web] Fixed "Invalid effort level" errors when a routine resumes a session, or a session starts with no set effort, in orgs where an admin caps a model's effort
* \[Claude Tag] Fixed the admin settings page hanging on a loading skeleton or going blank after a transient load failure; a section that fails to load now shows a Retry button
* \[Claude Tag] Fixed a Slack Enterprise Grid channel losing its Claude settings (repository, environment, access) after a Slack admin moved it to another workspace
* \[Claude Tag] Fixed `@Claude !restart` in a thread with its own session sometimes also posting a contradictory "this thread is handled by the channel session" notice
* \[Claude Tag] Fixed Markdown links whose URL is wrapped in angle brackets showing as literal bracket text in Slack instead of a clickable link
* \[Claude Tag] Fixed a workspace guest's top-level @mention in a channel where guests may use Claude sometimes getting a "your Slack account isn't connected" reply instead of an answer
* \[Claude Tag] Fixed a channel's long-running session being replaced with a fresh one mid-conversation; the scheduled refresh now waits until the channel and its threads are quiet
* \[Claude Tag] Fixed channel-settings cards clicked more than once telling the proposing session the change was refused after it had already applied; the outcome is now sent once
* \[Code Review] Fixed reviews sometimes ending as incomplete when one of the agents verifying a finding failed midway; the review now replaces that agent and reaches a verdict
* \[Code Review] Fixed a push-triggered review that was queued behind a running review still posting after the pull request had been converted to draft
* \[Code Review] Fixed reviews ignoring a directory's CLAUDE.md conventions when the PR edited a root file (e.g. README.md) that only shares a name with a file that CLAUDE.md lists

**2.1.267**

September 9, 2026

**Added**

* Added `maxEffortLevel` setting (top-level or per model under `modelSettings`): caps the effort level on every provider, including Bedrock, Vertex and Foundry; users can still pick a lower level
* Added `--system-prompt-snapshot off` to render the system prompt fresh on every request instead of reusing the conversation's recorded prompt (for iterating on prompt text)
* \[Claude Tag] Added a "Use a custom connector" link to the preset connection forms in Claude Tag admin settings, so you can switch to a custom connection without starting over

**Changed**

* Self-hosted runner: Changed `--use-anthropic-git-proxy` to be reported to the server at registration and to print a warning for each session that still clones through the legacy git proxy
* Gateway: Changed `forward_user_identity` upstreams to return a 429 as-is to a developer whose email was forwarded, instead of failing over to the next upstream, so the proxy's per-user limits hold

**7 improvements**

* Improved the `/diff` panel: it no longer flashes "0 files changed" and a spinner before settling, and its empty state is centered in the panel
* Improved the Bash tool's description guidance so Claude describes what a command does in plain words instead of echoing the command
* Improved sandbox guidance so Claude suggests `/copy` when clipboard commands such as `pbcopy` fail inside the sandbox
* Improved `--resume` first-render time for sessions with many Bash tool calls
* Improved prompt input responsiveness: keystrokes no longer occasionally wait a frame behind spinner or streaming repaints
* Improved prompt-cache stability: subagents and sessions started with `--system-prompt` or `--append-system-prompt` now record the system prompt and tool definitions once instead of re-rendering them
* Improved Artifact tool publish errors: when a publish is refused, the message now says why and what to do about it

**41 bug fixes**

* Fixed Cowork scheduled tasks in the cloud failing at startup for organizations whose managed settings require sandboxing
* Fixed `/context` and other local command output rendering blank on mobile clients
* Fixed shift+enter and option+backspace not working after reconnecting to a tmux or ssh session inside an agent view
* Fixed the dim last-prompt header not appearing at the top of the conversation when scrolling up in fullscreen mode
* Fixed Workflow `agent()` calls with large output schemas being refused in auto mode instead of being checked by the safety classifier
* Fixed a case where a marketplace entry path containing a backslash could bypass the containment check for fetched marketplaces on macOS and Linux
* Fixed expired AWS or Google Cloud credentials under a host app such as Claude Desktop retrying ten times with a generic "request failed" before the re-authenticate error appeared
* Fixed resuming a session after `/compact` or another slash command ran via `-p --resume`: a spurious "Continue from where you left off." turn is no longer inserted
* Fixed resuming a large session (transcript over 5 MB): parallel tool calls and their hook output are no longer dropped from the reloaded conversation
* Fixed managed `allowedHttpHookUrls`, `httpHookAllowedEnvVars` and `allowedChannelPlugins` to admit nothing, not everything, when unreadable
* Fixed `/login` on machines whose managed settings require Claude apps gateway sign-in: Esc now closes the dialog instead of doing nothing
* Fixed artifact publishes cut off by a dropped connection mid-upload: they now retry once when Claude Code can tell the upload never completed, instead of reporting an unknown outcome
* Fixed `effort:` frontmatter on custom commands, skills, and subagents being ignored on models whose default effort is still pinned (Opus 4.7, Opus 4.8, Fable 5)
* Fixed artifact publish failing with an unhelpful error when the page file isn't valid UTF-8 or contains a replacement character (U+FFFD); the error now names the line and column to fix
* Fixed `claude agents` `@` directory menu not listing repositories created after the session started
* Fixed Remote Control clients that join a Claude Desktop or VS Code session showing a stale permission mode until it was changed again
* Fixed `claude remote-control` exiting and dropping every attached session when its server credential expires (about 30 days after start); the host now re-registers and keeps going
* Fixed the usage-limit warning flickering on and off during a session when requests for different models or modes report different limit windows
* Fixed earlier reasoning being dropped when an MCP server re-sends, or a built-in tool re-renders, a tool the model already loaded
* Fixed a tool that disappears mid-conversation, from a disconnected MCP server or an upgrade, rewriting the tool list and discarding earlier thinking
* Fixed a background worker forked from a conversation adding EnterWorktree to the conversation's tool block mid-session, which broke prompt-cache reuse
* Fixed mid-session MCP and plugin tools being added to the tool list in sessions without ToolSearch, which broke prompt-cache reuse; supported models now receive them as deferred definitions
* Fixed switching models with /model re-sending every tool definition (a prompt-cache miss); commit and PR attribution text now arrives as a conversation note that updates on model changes
* Fixed resumed sessions rewriting the inline tool set when an MCP connector reconnects at a different moment than before
* Fixed resumed sessions re-rendering tool descriptions instead of replaying the recorded ones when the first turn ran a tool
* Fixed prompt-cache misses and dropped extended thinking when a claude.ai connector's tools change between a session and its resume
* Fixed resumed sessions rewriting earlier MCP tool announcements (and dropping extended thinking) before their connectors reconnect
* Fixed a prompt-cache break when a print-mode (`-p`) conversation is resumed interactively: the system prompt prefix no longer changes
* \[VSCode] Fixed the extension host hanging at 100% CPU when forking, editing an earlier message, or rewinding in a conversation whose saved transcript contains a cyclic parent link
* \[VSCode] Fixed pasting a screenshot on WSL2/WSLg inserting raw image bytes into the chat input; the image is now attached when the clipboard provides it, otherwise the paste is ignored
* \[VSCode] Fixed chat diff blocks always rendering with a dark editor theme; they now follow the active VS Code color theme, including high contrast
* \[VSCode] Fixed mixed right-to-left and English text rendering in the wrong order while typing in the message input
* \[VSCode] Fixed accepting an edit in the diff view on a file with Windows (CRLF) line endings failing with "String not found in file"
* \[VSCode] Fixed @-mentions dropping files whose paths contain spaces
* \[VSCode] Fixed the sessions list view failing to load in windows connected over Remote-SSH when the workspace folder exists only on the remote host
* \[VSCode] Fixed runaway ripgrep processes when viewing files in large or symlink-heavy workspaces
* \[Claude Code on the web] Fixed GitHub Enterprise Server sessions showing your GitHub account as disconnected once its token expired; PR and issue operations now refresh it automatically
* \[Claude Code on the web] Fixed `gh` and GitHub API calls failing in organizations without the Claude GitHub App; they now use your connected GitHub account and say so when none is connected
* \[Claude Tag] Fixed Claude replying "The API rejected the request as invalid" when the organization has run out of usage credits; the reply now says so and explains how to add more
* \[Claude Tag] Fixed thread requests to edit or delete a message Claude posted at the channel's top level being answered with a correction instead of reaching the session that posted it
* \[Claude Tag] Fixed **Connect** on Tool access requests under Admin settings > Review requests failing with "Authorization failed" or showing the requested access bundle as deleted

**2.1.266**

September 8, 2026

* Fixed a 2.1.265 regression affecting LLM-gateway and proxy setups: the undocumented `CLAUDE_CODE_USE_GATEWAY` environment variable, previously ignored unless `ANTHROPIC_BASE_URL` and `ANTHROPIC_AUTH_TOKEN` were both set, began forcing Cloud-gateway sign-in on its own in 2.1.265, so configurations that set it alongside an API key, `apiKeyHelper`, or custom auth headers failed every request with "Not signed in to the Cloud gateway". The variable on its own is ignored again; no configuration change is needed

**2.1.265**

September 8, 2026

**Added**

* Added `user.email` and `user.groups` to the telemetry Claude Desktop and Cowork send through a Claude apps gateway, matching terminal sessions
* Added support for pointing `--plugin-dir` at a folder of plugins: each child folder with a manifest loads, and children added or removed while running are picked up
* Added a 1 GB cap on tool results saved to disk; the in-conversation preview says when a saved file was truncated
* \[VSCode] Added automatic archiving of sessions inactive for a set period (new "Archive inactive sessions" setting, default 14 days)

**Changed**

* Updated the `.claude` folder permission option to say what it actually allows: editing files in the project's `.claude` folder (or `~/.claude`) for the session
* Changed machines with `forceLoginGatewayUrl` in managed settings to be Claude apps gateway sessions from startup, like `forceLoginMethod: "gateway"`; a leftover claude.ai login or API key is not used
* Changed image processing to use the runtime's built-in image support; the CLI no longer extracts a native image module to the temp directory
* Changed plugin display metadata to prefer the marketplace entry over `plugin.json` on the Installed tab and `claude plugin details`, filling gaps from `plugin.json`
* Changed Claude apps gateway sessions to export OpenTelemetry directly to a collector the gateway's managed settings name in `OTEL_EXPORTER_OTLP_ENDPOINT`, instead of through the gateway's relay; sessions without a named collector still use the relay

**7 improvements**

* Improved `--worktree` startup on large repositories: the new worktree is now checked out in parallel (git 2.32+)
* Improved `/workflows` agent detail: tool calls are marked running, failed or done, the subagent's task list is shown when it has one, and Enter unfolds the listed calls with their inputs and results
* Improved slash commands typed mid-prompt: matches now show in a list (Tab opens it outside fullscreen) instead of a single suggestion, and a plugin skill is now found by its bare name
* Improved remote MCP servers that need sign-in: Claude Code no longer registers an OAuth client with them until you actually authenticate
* Improved the time to resume long sessions that read many files
* Improved the error shown when an image over the size limits cannot be decoded: it now names the cause and how to fix it instead of only citing the limit
* Improved the Artifact tool's read of an artifact someone else wrote: the summary now treats the page as untrusted content and flags embedded instructions rather than relaying them

**34 bug fixes**

* Fixed resuming a foreground-spawned subagent changing its tool list and system prompt prefix, which broke prompt-cache reuse for that agent
* Fixed agent teammates and resumed subagents moving SubagentStart hook context and preloaded skills out of the prompt prefix on later turns, which broke prompt-cache reuse
* Fixed resume after the previous process died while a tool was running: the last prompt is no longer rewritten, and the interrupted tool call is kept and marked interrupted
* Fixed `/model opusplan[1m]` being rejected with "Model not found"
* Fixed syntax-highlighted code in permission prompts and messages sometimes omitting a character after a Ruby `?`, Erlang `$`, or Perl `$` sigil
* Fixed the fullscreen transcript jumping by one row whenever the slash-command or @-file suggestion list opened or closed
* Fixed a plugin path containing a backslash bypassing the symlink containment check on macOS and Linux
* Fixed plugin directories whose names begin with two dots being wrongly refused as outside the plugin root
* Fixed VS Code and SDK sessions occasionally requiring re-login when a session was closed while refreshing its token
* Fixed Remote Control sessions sending the end-of-turn signal before the reply's last message, which could show a reply as finished in the Claude app before its last part arrived
* Fixed background (`--bg`) sessions occasionally being retired mid-turn when a message arrived just before the idle timeout
* Fixed Claude Code's own git status and diff probes running clean filters configured by a nested repository inside the working tree
* Fixed the advisor tool and its instructions being re-decided per request from the request's model; the decision is now made once and announced in the conversation when it changes
* Fixed artifact publish accepting connector tool names the connector doesn't expose; the publish is now refused when none of the declared tools exist, and warned when only some don't
* Fixed `/add-dir <subdirectory>` refusing to load a subdirectory's agents when managed settings lock only skills to plugins, and promising agents when only agents are locked
* Fixed two-key keyboard shortcuts cancelling silently when the second key arrived more than a second later, as happens inside tmux; they now wait 3 seconds and show a notice when they time out
* Fixed forked skills (`context: fork`) not streaming their kickoff prompt and, with `--forward-subagent-text`, their text turns as progress events in stream-json
* Fixed a plugin's default component folder that the OS cannot check, such as a symlink loop, being silently skipped; it is now reported in `/plugin` with the error code
* Fixed the Claude apps gateway's OTLP telemetry relay pausing all forwarding to a collector for 30 seconds after it rejected a few payloads as malformed or too large
* Fixed `/plugin` Discover/Browse and `claude plugin list --json --available` showing no description or display name for marketplace plugins whose metadata lives only in their `plugin.json`
* Fixed `/login` showing "no gateway URL is configured" when re-run in a session that signed in to a Claude apps gateway set by managed settings
* Fixed `/model` claiming a model was "saved as your default" when the settings file couldn't be written; it now says the save failed and why
* Fixed `/clear` from Remote Control waiting on SessionStart hooks and on open terminal dialogs before completing
* Fixed the `/config` dialog changing height when switching between its tabs
* Fixed resuming a workflow run after its container restarted; a resume whose run journal is missing now fails with a clear error instead of rerunning every agent
* Fixed the `claude-api` skill's error-code reference: model access failures return 404 and unavailable beta headers return 400, not 403
* Fixed non-interactive sessions (`-p` with stream-json input, Agent SDK, cloud sessions) resetting the shell working directory at each new user message; a `cd` now persists across turns
* Fixed MCP servers configured as `http` that only speak the legacy HTTP+SSE transport never connecting; Claude Code now falls back to SSE as the MCP spec describes
* Fixed some claude.ai connectors in cloud sessions showing as needing authentication even though they are connected in claude.ai (servers that answer an unsupported request with HTTP 401)
* Fixed remote sessions keeping their sandbox container alive while a connector approval or sign-in link waits for you
* Fixed resumed sessions showing long model-facing recovery instructions in "background task didn't finish" notices instead of a short status line
* Windows: Fixed Read, Write and Edit refusing every file ("symlink resolution changed after permission was checked") when running inside an AppContainer or restricted-token sandbox
* \[VSCode] Fixed the sidebar chat coming back blank after Reload Window or a restart when the conversation had been open for more than 10 minutes
* \[VSCode] Fixed the timeline dot sitting below the text on the "Remote Control is active" message

**2.1.263**

September 6, 2026

* Bug fixes and reliability improvements

**2.1.261**

September 4, 2026

**Added**

* Added an "Organization policy" line to `/status` and `claude doctor` that says why your organization's policy could not be loaded, such as a proxy not passing the endpoint through
* Added `bashOutputMaxChars` and `taskOutputMaxChars` settings to raise how much command and background-task output Claude receives inline before it is saved to a file, up to 128K characters
* Added `--append-subagent-system-prompt-file` to read the subagent system prompt from a file, for prompts too large to pass on the command line
* Added `/skill-doctor` to show which loaded skills go unused and what they cost in context, so you can prune them
* \[VSCode] Added a "Build a custom style" walkthrough to the Output styles menu that writes a custom output style file and lists it right away
* \[VSCode] Added an Add server form and a Remove action to the MCP servers dialog, so MCP servers can be added and removed without leaving the IDE
* \[VSCode] Added a hollow ring in the session list for sessions open in a terminal, another VS Code window, or Claude Desktop, so they no longer look closed
* \[VSCode] Added a fold button to permission and question prompts so the conversation behind them can be read without dismissing them; the space beside the prompt now scrolls the conversation
* \[VSCode] Added "Archive session" to the session list's right-click menu and gave Unarchive its own icon

**Changed**

* Changed a Claude apps gateway 403 on the managed settings load (at startup or after `/login`) to say Claude Code may not be enabled for the organization, instead of advising a new sign-in
* Changed machines whose managed settings pin `forceLoginMethod: "gateway"` to ignore a leftover API key or claude.ai login and ask for `/login`; Bedrock, Vertex AI, and Foundry sessions are unaffected
* Changed auto mode to treat a link that packs content into a public diagram renderer's URL as an upload to that site: no longer auto-approved unless you asked for it
* Changed the prompt's word-editing keys to match Bash: Ctrl+W deletes back to whitespace, Alt+F and Alt+D stop at word end, punctuation separates words; `keybindingFlavor` no longer has any effect
* Changed `/context` token counting to use a local estimate when the token-counting API is unavailable, instead of extra small-model requests
* \[VSCode] Changed the model picker to one flat list of every model, with rows kept for older model spellings listed last

**5 improvements**

* Improved the `/model` picker and the VS Code model pill to show a model's name instead of its raw Bedrock, Vertex AI, or LLM gateway ID when Claude Code recognizes it
* Improved startup on Google Vertex AI when `GOOGLE_APPLICATION_CREDENTIALS` is set: API client creation no longer re-runs Google Cloud project discovery or spawns extra `gcloud` processes
* Improved streaming performance: already-rendered blocks are no longer re-checked by layout on each update
* Improved the dangerous-`rm` safety prompt to also catch `rm -rf` on positional parameters and inside double-quoted `sh -c` scripts
* Improved handling when the API sends no response headers: the retry now waits up to `API_TIMEOUT_MS` (10 minutes by default) instead of another 3 minutes, and the messages say what to change

**47 bug fixes**

* Fixed typed or pasted characters occasionally landing out of order or being dropped during fast input or key repeat
* Fixed `/add-dir <subdirectory>` printing a false "couldn't be resolved" error when the working directory is on a `/net` automount
* Fixed the Bedrock setup wizard hanging when AWS or an AWS credential helper never responds (it now times out with a clear error), and its model checks failing behind a TLS-inspecting proxy
* Fixed cloud sessions discarding a plugin synced from claude.ai when managed settings force-enable it in `enabledPlugins`, then falling back to a marketplace clone that could fail
* Fixed being unable to delete the character immediately before an inline `[Image #N]` chip in the prompt input
* Fixed resuming a session losing hook output and other context around parallel tool calls, which changed the resumed request
* Fixed Remote Control showing a stale permission mode when a phone, browser, or claude.ai app attaches to a terminal session or after the mode changes in the terminal
* Fixed Remote Control sessions showing as still working (stuck spinner and Stop button) after stopping a turn from a connected phone or browser, or after a local slash command like `/clear`
* Fixed SDK and cloud sessions ignoring a Stop or interrupt sent just after the first prompt, before the turn had started; the turn now stops instead of running to completion
* Fixed Remote Control uploading a session pulled with `/teleport` into the connected session, which appeared appended to the original on phone and web
* Fixed Remote Control's inbound event stream failing behind TLS-inspecting corporate proxies on native Windows
* Fixed Remote Control sessions showing the default effort level on claude.ai when the effort comes from settings
* Fixed `gcpAuthRefresh` opening a browser at startup when the Google credential check was slow, even though the credential was still valid
* Fixed claude.ai connectors staying absent for the whole session when the startup connector fetch timed out — the CLI now retries in the background
* Fixed sustained high CPU usage when a background agent could not be resumed and its wake-up was retried in a tight loop
* Fixed feature flags gated to a newer version occasionally applying to an older Claude Code version running on the same machine
* Fixed `/usage` and the VS Code usage panel dropping a model-specific weekly limit row when the usage endpoint is rate limited or when opened right after startup
* Fixed `claude -p --resume <file>` adopting a malformed session ID recorded in the transcript; it now resumes under a fresh session ID instead
* Fixed the terminal progress indicator (iTerm2, Ghostty, ConEmu) showing the session as finished while a background workflow or agent was still running
* Fixed a rare layout glitch where a box could render with the wrong height after its container switched between row and column direction
* Fixed Claude apps gateway client IP when a trusted proxy appends a port to `X-Forwarded-For`; with an access list set, an unreadable entry now gets 403
* Fixed Claude apps gateway telling Claude Desktop to export OpenTelemetry as JSON even when the terminal CLI uses protobuf, so protobuf-only collectors rejected Desktop's data
* Fixed Desktop and web showing a session as busy while it only watches an artifact for updates
* Fixed Claude in Chrome `file_upload` failing with "paths: expected array, received undefined" in local Cowork sessions run from the Claude Desktop app
* Fixed `SendMessage` to an offline Remote Control session on another machine reading as delivered; the result now says delivery is queued until that machine reconnects
* Fixed plugin install hints from CLIs run in background Bash commands: they are now detected, and the raw `<claude-code-hint>` tag no longer leaks into the conversation
* Fixed in-process agent-team teammates re-sending their first-turn tool and skill announcements on the second turn, which changed the request prefix and missed the prompt cache
* \[VSCode] Fixed a session teleported from Claude Code on the web treating a question that was cut off when the cloud session shut down as declined
* \[VSCode] Fixed the session tab's Rename box opening empty for a tab restored with the window; it now starts with the current name
* \[VSCode] Fixed collapsed sections in the session list panel briefly showing expanded each time the panel loaded
* \[VSCode] Fixed Focus view showing a tool call as still running after Claude had moved on, such as while a question waited for your answer
* \[VSCode] Fixed the session list's active-row highlight going stale when an unfocused Claude tab's session ID is corrected
* \[VSCode] Fixed Cmd/Ctrl+Shift+T reopen and deep-link opens placing the Claude tab outside the Claude editor group when a Claude tab has focus
* \[VSCode] Fixed the session tab's "Add to group" putting a session opened from Claude Code on the Web in two groups; it now moves the entry the session list shows
* \[VSCode] Fixed the model picker showing models an organization has since disabled until the window was reloaded twice
* \[VSCode] Fixed a tab opened from the session list jumping back to that session, and a tab opened from a Web session restarting its teleport or staying empty, after VS Code reloads the tab's view
* \[VSCode] Fixed `/btw` side-question history from earlier sessions being overwritten when a question is asked right after a window reload or while a settings file has errors
* \[VSCode] Fixed the pending question card not reappearing after the Claude panel reloads when signed in with a Claude.ai or Console account
* \[VSCode] Fixed claude.ai-only features staying visible in a window's other Claude panels after one panel picked up a third-party provider from a settings file
* \[VSCode] Fixed the sign-in screen appearing despite the Disable Login Prompt setting when Claude Code reports no login or a request fails for lack of one
* \[VSCode] Fixed the next queued permission prompt keeping text typed on the previous prompt and accepting an immediate second click
* \[VSCode] Fixed install-plugin links opening the Claude sidebar without the install dialog in a window where only the session list had been shown
* \[VSCode] Fixed the sidebar usage meter staying empty on a new window until the Account & usage dialog was opened, and a 0% usage limit being left out of the meter
* \[VSCode] Fixed "Start new session in this group" losing the group after New conversation, and a missing unread dot for a session that finished before the sidebar's unread list loaded
* \[VSCode] Fixed the editor tab badge showing unread during a running turn or missing on a tab opened from the session list, and "Add Session Tab to Group" doing nothing for an archived session
* \[VSCode] Fixed "Enable Remote Control for all sessions" so flipping it also applies right away to sessions open in other VS Code windows
* \[VSCode] Fixed the session list's Open filter for sessions continued from claude.ai whose tab was still recorded under the web session, and labeled the filter menu's sections for screen readers

**2.1.260**

September 3, 2026

**Added**

* Added a diff panel that opens beside the conversation in fullscreen mode and shows your uncommitted changes as Claude edits; toggle it with `/diff`
* Added a likely cause for prompt-cache misses (e.g. tool definitions or system prompt changed, idle past the TTL) to `/cost` and the status line's `prompt_cache` field
* Added `/reload-plugins` to headless sessions, so it appears in the Claude Code Desktop and SDK command lists
* Added a text form of `/advisor` (`/advisor`, `/advisor <model>`, `/advisor off`) for the desktop app, Remote Control, and other headless (`-p`/Agent SDK) sessions
* Added `oidc.scope_on_refresh` to the Claude apps gateway for IdPs that return an id_token on refresh only when asked for `openid` again
* Added Claude apps gateway support for newer Claude Desktop keys in `desktop` policy blocks, including `userPluginMarketplacesEnabled` and `userPluginUploadsEnabled`
* \[VSCode] Added the selected effort level to the footer model pill, fixed a stale effort level after switching models, and returned the footer pills to their earlier compact size
* \[VSCode] Added Open and Closed to the session list's status filter menu

**Changed**

* Reverted the 2.1.259 change applying `Read()` deny rules to Bash arguments; it denied `npm run build` under a `Read(./**/build/**)` rule in every mode and made `cd … && grep` prompt even in auto mode
* Updated the bundled `claude-api` skill so its Go, Java, and C# samples use current-generation model IDs, and clarified that cheaper worker or sub-agent models should be current-generation too
* Changed `ctrl+l` / `cmd+k` in fullscreen mode to clear the transcript view like a terminal `clear`; scroll up to see earlier messages
* Changed permission rules with text after the closing parenthesis (e.g. `Bash(ls) x`), which never matched anything, to be reported as invalid settings instead of being silently ignored
* Changed server-managed settings so a managed CLAUDE.md (`claudeMd`) no longer triggers the security approval dialog; hooks, shell-command, sandbox, and unsafe `env` settings still require approval
* Changed Claude in Chrome to follow your organization's Claude in Chrome admin setting; when an admin turns it off, `--chrome`, `/chrome` and the browser tools are unavailable
* Changed Claude apps gateway to send `orgPluginSettings` in the list form read by Claude Desktop 1.15200.0 and later; older desktops ignore it
* Changed Claude apps gateway to also refuse to start, naming the field, when a `desktop` policy misspells a field in a nested object of a `managedMcpServers` or `orgPluginSettings` entry
* Changed commands typed at the `!` bash-mode prompt to run outside the sandbox even when strict sandbox mode (`sandbox.allowUnsandboxedCommands: false`) is on, like typing into your own terminal
* Changed self-hosted runner `--kill-session-after-min` to release a session that is only waiting on its user (paused, resumable on the next message) instead of killing it and reporting a failure
* Removed the one-hour time limit on background commands started by subagents; they now run until they exit or are stopped, matching the main session

**9 improvements**

* Improved structured output: Workflow `agent({schema})` rejects a JSON Schema that can never be satisfied up front, and retry-cap errors now include the last validation failure
* Improved deleting a background session whose worktree has unpushed commits: the message now names the branch and commit count, and deleting again discards the worktree
* Improved the Claude apps gateway's refresh-failure log to name the step that failed
* Improved idle CPU usage of non-interactive (`-p` / SDK) sessions
* Improved the Claude apps gateway on Amazon Bedrock: input tokens for an aborted request are now counted with AWS's free CountTokens API (grant `bedrock:CountTokens`) instead of a one-token request
* Improved the settings error for rules such as `Edit(C:\dir\(name)\**)`, where `\(` is read as an escaped parenthesis rather than a path separator, to suggest an unambiguous spelling
* Improved auto-compact for 1M-context models: Opus and Fable sessions now compact shortly before the 1M-token limit, and recovery compaction on very large contexts no longer times out at 10 minutes
* Improved `/ultrareview` and `claude ultrareview` to wait up to 45 minutes (previously 30) for long-running cloud reviews
* Improved `/effort` on Claude Fable 5.1 so changing effort mid-session no longer invalidates the prompt cache

**38 bug fixes**

* Fixed `Edit`/`Write`/`Read` permission rules whose path contains parentheses being dropped as invalid or ignored by the Bash sandbox, which left "read-only" folders writable
* Fixed one file permission rule with an uncompilable pattern (e.g. an unclosed `[`) making every file edit fail with `Invalid regular expression`; such a deny rule now guards the literal path it spells
* Fixed Bash permission checks auto-approving zsh commands that hide a command substitution in a REPORTTIME, REPORTMEMORY or DIRSTACKSIZE assignment; these now prompt for approval
* Fixed Bedrock model discovery, token counting and AWS SSO/STS credential calls failing with "unable to get local issuer certificate" when the corporate root CA is only in the OS certificate store
* Fixed `permissions.blockReadsOutsideWorkingDirectories` on macOS hiding the user's git config from sandboxed git and hiding a worktree-isolated sub-agent's own checkout
* Fixed managed settings not loading for claude.ai Enterprise/Team users who also had a leftover API key from an earlier `/login`
* Fixed `/status` listing a signed-in claude.ai account and a configured API key as if both were in effect; the credential not in use is now marked
* Fixed managed `skillOverrides` entries keyed on a bundled skill's alias (e.g. `checkup` for `/doctor`) not applying, and `Skill(name)` deny rules not covering a nested skill listed as `<dir>:name`
* Fixed `model: fable` agents ignoring the `[1m]` tag on an `ANTHROPIC_DEFAULT_FABLE_MODEL` pin and silently running with a 200K context window
* Fixed the `/model` picker not showing Fable 5.1 for organizations that can use it, which was only accepted when typed as `/model claude-fable-5-1`
* Fixed prompt caching on Claude Fable 5.1 not covering the context attached after tool results, so it was re-sent as uncached input on every tool-call turn
* Fixed model switching staying blocked for the rest of the session after a plugin hook load failure; each switch now re-checks and the refusal names the cause
* Fixed model switching being blocked for the session when an organization-managed plugin's marketplace could not be loaded
* Fixed SDK-provided MCP servers (e.g. Desktop connectors) sometimes missing from the first turn and only appearing on the next one
* Fixed Claude in Chrome tools failing with "Not connected" mid-task in cloud-hosted claude.ai sessions when a connector was added or removed
* Fixed flags, joined emoji and accented letters splitting across wrapped lines, and stale text staying on screen when a flag or joined emoji falls in the terminal's last two columns (now shown as `…`)
* Fixed Remote Control accepting a model pick that is not a valid model name; it is now refused with an error instead of failing on the next message
* Fixed `/rewind` and `--rewind-files` reporting success when checkpoint backup files were missing and nothing was actually restored
* Fixed `/rewind` leaving stale file-read tracking from the rewound-away turns, which caused "File unchanged since last read" stubs and full-file re-injection after external edits
* Fixed `-p --resume`/`--continue` (as used by the desktop app) failing on every retry once a session's worktree directory lost its git metadata; it now fails once, then resumes without the worktree
* Fixed a subagent that resumed another agent via SendMessage never being woken by that agent's completion (the notification went to the main conversation instead)
* Fixed agent teams: an in-process teammate's transcript losing messages, or going blank, during long API retry waits (e.g. under `CLAUDE_CODE_RETRY_WATCHDOG`) as retry notices evicted real messages
* Fixed a session that moved to the background appearing twice in ListAgents (once as a phantom "interactive" twin with the same name) and receiving SendMessage deliveries in the viewer
* Fixed intermittent "task output swap refused" errors when many sessions share a project directory
* Fixed Ctrl+Z in fullscreen leaving the shell on the alternate screen, drawn over the paused interface
* Fixed Workflow tool subagents being restarted as stalled while a long context compaction was still in progress
* Fixed plugins from a URL marketplace failing to install with "marketplace entry path does not stay inside the marketplace directory" when a host app (e.g. Claude Desktop) stores it as a directory
* Fixed an extra browser tab opening when an artifact is published in a session you're driving from claude.ai, the desktop app, or mobile (Remote Control)
* Fixed the Artifact tool's first call failing with an "Invalid tool parameters" validation error in some Cowork sessions
* Fixed IDE line selections being dropped when running a skill or slash command (the "N lines selected" context now reaches Claude)
* Fixed repository detection for GitLab projects in nested subgroups (e.g. `gitlab.com/group/subgroup/project`)
* Fixed `owner/repo#123` issue references in rendered output linking to github.com when working in a GitLab repository; they now link to the gitlab.com issue
* Glob/Grep: Fixed the search path being probed on disk before the permission check; a missing path is now reported after permission is decided, as Read does
* \[VSCode] Fixed the welcome screen disappearing in a new session when Remote Control turns on automatically
* \[VSCode] Fixed the session history picker loading a session a second time when it is already open in another tab; it now switches to that tab
* \[VSCode] Fixed the session tab's Rename command silently doing nothing while the tab's view was reloading; it now always applies
* \[VSCode] Fixed a half-finished message, an empty tool card or an extra "Thought for" line staying on screen after Claude Code retried a dropped response
* \[VSCode] Fixed "Enable Remote Control for all sessions" not applying to a session tab that was still starting when the toggle was flipped

**2.1.259**

September 2, 2026

**Added**

* Added `managedMcpServers` managed setting: organizations can provide HTTP/SSE MCP servers to every user (same entry shape as `.mcp.json`); entries that name a command to run are skipped
* Added `--permission-prompts none` for unattended headless hosts: anything that would prompt is denied automatically while the active permission mode (including auto mode) keeps deciding
* Added recognition of `glab mr create/merge/close/reopen/note/update` so GitLab merge requests show as `MR !N` in the collapsed tool summary and refresh the footer MR badge
* Added `--json` to `claude plugin validate` for a machine-readable validation report
* \[VSCode] Added an Active quick filter and a status filter menu (Needs input, Working, Completed) to the session list sidebar

**Changed**

* Changed `allowedMcpServers` to govern only servers users add: a literal `managed-mcp.json` server your allowlist used to filter out now loads on upgrade; use `deniedMcpServers` to keep it off

**5 improvements**

* Improved terminal resize and first-render performance for long responses by reusing text measurements
* Improved `/workflows` agent detail: JSON outcomes are pretty-printed with syntax colors and real line breaks, and long outcomes fold behind an expand toggle
* Improved headless/SDK session start: the first turn begins up to 50 ms sooner when MCP servers finish connecting
* Improved `/install-github-app` to explain it is GitHub-only and point to the GitLab CI/CD docs when run inside a GitLab repository
* Improved nested background subagent results to be saved in the parent subagent's transcript, so resumed subagents keep them and shared transcripts show the delivery

**26 bug fixes**

* Fixed concurrent sessions silently reverting each other's `~/.claude.json` changes — workspace trust no longer resets and MCP/project state is no longer lost when running many sessions at once
* Fixed a conversation whose thinking was rejected once being rejected again on every later turn
* Fixed Bash `Read()` deny rules not covering files given as option values (`--ignore-revs-file=.env`, `-f.env`, `@file`), `git diff`/`git grep` file operands, or `cd DIR && cat FILE` compounds; `grep -r`/`cp -r` over a directory holding a denied file now asks
* Fixed the prompt cache being invalidated when the OAuth token refreshed in sessions with telemetry disabled
* Fixed fullscreen mode showing a blank conversation after a long turn with hundreds of tool calls
* Fixed auto mode running a turn on a model it doesn't support when a command or skill's frontmatter `model:` named one; the turn now keeps the session model
* Fixed `CLAUDE_CODE_MAX_CONTEXT_TOKENS` being ignored for Vertex-style model IDs (`@YYYYMMDD` suffix) of model versions Claude Code doesn't recognize
* Fixed the live output preview of a running shell command hiding its newest lines when an earlier line wrapped
* Fixed a background GitHub connection check that ran on every launch for claude.ai users; the result is now remembered across launches
* Fixed `--resume` failing (and `--continue` opening an empty conversation) when a saved session contains an attachment entry with no payload
* Fixed frontmatter `model:` on custom commands and skills being ignored in interactive sessions
* Fixed Artifact publishing failing once with an "unexpected parameter `note`" error in conversations continued from an older version
* Fixed managed `forceRemoteSettingsRefresh` being ignored at startup when a policy helper configured by MDM or the managed settings file had already run
* Fixed worktree isolation refusing hook-created worktrees on machines where `git rev-parse` fails with a message other than "not a git repository"
* Fixed OpenTelemetry metrics and events from cloud sessions missing the `user.email`, `organization.id`, and `user.account_uuid` attributes
* Fixed MCP servers that disconnect while their tools are being listed at startup showing as connected with no tools instead of reporting the error
* Fixed the file edit permission dialog sometimes showing a changed line cut short with no indication
* Fixed repository detection dropping a known repo identity after a transient git probe failure
* Fixed managed settings silently going unenforced when the managed-settings file, a drop-in, the MDM plist, or the HKLM value cannot be parsed: Claude Code now refuses to start and names the source
* Fixed Stop not actually stopping background agents and workflows in remote-control sessions: killed tasks now stay visible and re-stoppable until their processes exit
* Fixed resuming a workflow run while its previous stopped run was still exiting, which could run duplicate copies of its agents
* Fixed marketplace repo URLs on github.com with a trailing slash or dangling `?`/`#` producing an unusable `.git` clone URL
* Fixed blocking Stop hooks causing the turn after a block to lose the model's reasoning from that turn and, on some models, miss the prompt cache
* Fixed remote (claude.ai) sessions taking 60 seconds to start a turn after a browser-hosted MCP server's page had gone away
* Fixed worktree-isolated sessions refusing common Bash loops, xargs pipelines and launcher-wrapped commands that cannot reach the main checkout
* Fixed remote and scheduled sessions doing nothing after a connector-tool permission prompt was approved while the session was paused

**2.1.258**

September 1, 2026

* Fixed Claude Code failing to launch on macOS 12 (Monterey), a regression introduced in 2.1.255
* Fixed remote and scheduled sessions failing with "user messages must have non-empty content" after a re-sent permission approval could not be applied

**2.1.257**

September 1, 2026

**Added**

* Added Claude Fable 5.1 (`claude-fable-5-1`), now the default Fable model — 1M context, $10/$50 per Mtok with \$0.25/Mtok cache reads
* Added "Time format" (`timeFormat`) and `timeZone` settings: 12-hour, 24-hour, 24-hour UTC, or a strftime pattern for the turn-end clock and transcript-view timestamps
* Added a Containment Escape rule to auto mode so cloud metadata-credential fetches, egress evasion, and cross-tenant reach are no longer auto-approved unless your environment marks them expected
* Added `CLAUDE_CODE_SUBAGENT_MODEL_FORCE` to apply `CLAUDE_CODE_SUBAGENT_MODEL` (or the main model) to every subagent, ignoring per-spawn and agent-definition model overrides
* Added `s` in `/effort` to change effort for the current session only, matching `/model`
* Added a `/doctor` warning for stale sandbox mask files left by a killed session
* Added a one-time prompt in auto mode before the first file read outside the working directories, with the option to block such reads (`permissions.blockReadsOutsideWorkingDirectories`)
* Added support for a gateway-supplied `description` on discovered `/model` picker entries (`CLAUDE_CODE_ENABLE_GATEWAY_MODEL_DISCOVERY`); entries without one still read "From gateway"
* \[VSCode] Added collapsible ACCOUNT & USAGE and SESSION MANAGER section headers to the session list panel, with the account email, the usage meter, and a View details link opening the usage dialog
* \[VSCode] Added a model pill to the input footer that shows the current model and opens the model picker, with an Effort row and a "More models" page
* \[VSCode] Added a collapse toggle to the Ungrouped section of the session list
* \[VSCode] Added output style selection to the command menu, including custom styles

**Changed**

* Changed `--effort` to lift a new model's default-effort hold for that session only rather than permanently; an effort picked on claude.ai for a Remote Control session now applies during the hold
* Changed a `policyHelper` in MDM or `managed-settings.json` shadowed at launch by cached server-managed settings to run (or exit) as soon as the fetch reports them removed, not at the next launch
* Changed `managedSourcesBehavior: "merge"` to take `sandbox.credentials.awsPairs` and `sandbox.ripgrep` whole from the highest managed source that sets them instead of combining the sources' values
* Changed gateway model discovery (`CLAUDE_CODE_ENABLE_GATEWAY_MODEL_DISCOVERY=1`) to run even when `CLAUDE_CODE_DISABLE_NONESSENTIAL_TRAFFIC` is set, since it only queries your gateway
* Changed `claude --resume <session-id> --bg` to continue that session under its own ID when nothing is running it, instead of silently starting a copy; a copy is now announced
* Changed `/btw` history browsing from `←`/`→` to `Shift+←`/`Shift+→` (or `[`/`]`), stepping through your recent side questions and back to the live answer
* Changed `defaultMode: "bypassPermissions"` in `.claude/settings.json` or `.claude/settings.local.json` to be ignored, like `"auto"`; set it in user or managed settings, or pass `--permission-mode`
* Changed `fable` and `best` in Claude apps gateway sessions to keep resolving to Fable 5 for now, since gateways not yet configured for Fable 5.1 reject it; pick Fable 5.1 in `/model` to use it
* Changed `--add-dir`, `/add-dir`, and `additionalDirectories` to refuse network paths (UNC shares, `/net/<host>` automounts) with a message before touching them; on Windows use a mapped drive letter
* Changed Claude apps gateway sign-in and token refresh requests to verify the gateway's pinned TLS certificate, as the managed settings fetch already does
* Changed Cowork and claude.ai cloud sessions: reading an artifact that isn't yours now always asks you first, even in auto mode
* Removed the Ctrl+E command explanation on Bash and PowerShell permission prompts
* \[VSCode] Changed the action menu to list slash commands in a filterable "Slash commands" dialog instead of inline; picking one runs it; the MCP servers dialog gained the same filter box
* \[VSCode] Changed "Delete session" to "Archive session": archived sessions move to a collapsible "Archived sessions" group at the bottom of the list with an Unarchive action

**11 improvements**

* Improved rendering performance: less re-render work per turn in long conversations, streaming no longer slows down as the reply grows, and background-agent updates no longer re-render the whole screen
* Improved prompt input responsiveness by reducing per-keystroke rendering work
* Improved policy helper diagnostics — refresh failures now show in `/status`, declining the managed-settings dialog prints why Claude Code exited, and helper timeouts are reported as timeouts
* Improved `/code-review --comment` to post findings on GitLab merge requests via `glab mr note` instead of reporting the target as unsupported
* Improved notifications: an MCP elicitation or permission ask queued under another dialog now sends its idle desktop notification at the same delay as a visible ask
* Improved verbose/transcript output: async hook completion notices that arrive together now appear on one line instead of one line per hook
* Improved `claude self-hosted-runner --configure-git` to also enable git push negotiation, so the first push of a new branch from a stale clone uploads only the new commits instead of the whole tree
* Improved liveness reporting to SDK hosts while a response is held open by gateway keep-alives, so long waits under a raised `CLAUDE_STREAM_IDLE_TIMEOUT_MS` are not mistaken for a hung session
* Improved MCP connection and OAuth debug/error logs so credentials carried in a server's URL or request headers are redacted
* Improved `/fork` to keep the original conversation's prompt cache in the new background session: its worktree briefing now arrives as a message instead of a system-prompt change
* Improved emoji autocomplete to accept the remaining GitHub/Slack shortcode aliases (`:satisfied:`, `:telephone:`, `:collision:`, …)

**67 bug fixes**

* Fixed settings in a `.claude/` folder created after startup not being picked up until restart
* Fixed sessions dispatched from an agent view opened with `←` always starting in the original session's permission mode, overriding the target directory's `defaultMode` and the agent's `permissionMode`
* Fixed `keybindings.json` rebinds of Ctrl+G being ignored in `claude agents`; its Ctrl+S / Ctrl+T are now rebindable via the new `Agents` context
* Fixed background sessions failing to start on macOS npm installs during a self-update, and on Windows when a stale daemon lock file pointed at a reused process id
* Fixed the working spinner stopping while a response streams behind a slash-command panel
* Fixed a background session's `state.json` `detail` repeating its own dispatch prompt after a scheduled wake-up
* Fixed `claude agents` keeping a background session you re-prompted buried in Completed after it finished again; Completed now orders by the latest finish
* Fixed `claude --bg` from a directory that was just deleted reporting "backgrounded" and leaving a crashed session row; it now prints the reason and exits 1
* Fixed Remote Control connecting mid-session re-sending the Bash tool definition, causing a prompt-cache miss
* Fixed a doubly-listed custom `Authorization` header overriding the configured credential on Bedrock, Mantle, Vertex, and WIF, and the Vertex setup wizard picking up a leftover Anthropic profile from `~/.config/anthropic`
* Fixed Claude apps gateway sending stray host `Authorization` or profile headers to Foundry, Vertex, and Bedrock, and Foundry Entra ID upstreams not starting when `ANTHROPIC_FOUNDRY_API_KEY` is set
* Fixed a leftover Anthropic API key or auth token being sent alongside your Foundry subscription key in API-key mode
* Fixed `/schedule` routines whose prompt was saved without a message role and then ran with nothing to do
* Fixed `claude agents` not saying that a background session is waiting for you to approve a message from another session, or who sent it
* Fixed a prompt stashed with Ctrl+S inside an opened background session being lost when the session went idle or was stopped and then reopened
* Fixed telemetry (OTEL) settings pushed through server-managed settings being ignored on warm starts, including desktop-app Code sessions
* Fixed a teammate permission request being answered twice when the leader's mailbox write was briefly locked
* Fixed a phantom duplicate slash-command row rendering below the in-flight turn while a command's auto-continued response streamed
* Fixed `policyHelper` `timeoutMs` and `refreshIntervalMs` values above the timer maximum (2147483647) causing failures or re-runs every millisecond; they are now clamped
* Fixed the token counter freezing or crawling after switching to another subagent's transcript, and made background subagents' and teammates' counters update live while a response streams
* Fixed sandbox network hosts written with a trailing dot (`example.com.`): a `deniedDomains` entry didn't block the host inside the sandbox, and "don't ask again" for such a host kept prompting
* Fixed dismissing the Remote Control consent prompt (Esc, or `n` at `claude remote-control`) counting as consent, so the next request connected without asking
* Fixed `/mcp` reconnect and enable still connecting a settings-file MCP server that a managed MCP allow/deny list or `strictPluginOnlyCustomization` loaded after startup should block
* Fixed `claude mcp remove` leaving a remote server's stored OAuth credentials behind when `strictPluginOnlyCustomization` locks MCP to plugin-only servers
* Fixed Remote Control (`claude remote-control`) sessions started from the Claude app ignoring the selected model and running on the machine's default instead
* Fixed `--disallowedTools` and session deny rules being dropped after the first settings reload when `allowManagedPermissionRulesOnly` is enabled
* Fixed `--resume` listing a backgrounded conversation twice and `--continue` reopening its stalled pre-background copy; `--continue` now also opens finished background sessions
* Fixed fullscreen mode not letting you click `!` shell command output to expand it
* Fixed background sessions left running an older Claude Code binary piling up across auto-updates instead of being retired
* Fixed `claude agents --json` briefly switching the terminal to raw mode and undoing another program's terminal settings on exit
* Fixed Proactive output style sessions busy-looping with filler messages and repeated log reads instead of idling while a background command or Monitor they started is still running
* Fixed subagents stopping when a response was cut off mid-stream by a computer sleep, dropped connection, or server error; they now automatically continue instead of ending with an incomplete response
* Fixed `←` doing nothing in the `/btw` panel inside a `claude agents` session: it now returns to the agents list (even mid-answer), and the panel comes back when you reopen the session
* Fixed sessions with an advisor model set missing the prompt cache on background requests (compaction, `/recap`, prompt suggestions) and re-sending the full conversation uncached each time
* Fixed `claude -p` exiting about 5 seconds after its final result while a Monitor the model armed was still running; it now waits for the watch to fire or time out
* Fixed a `permissions.ask` rule being skipped in auto mode when the matching command ran inside a compound command or subshell, letting it run without the confirmation prompt
* Fixed plugins being able to read files outside their own directory through a declared command, agent, skill, hooks or other component path that is a symlink; such paths are now refused with an error
* Fixed `/add-dir` rejecting a directory inside the current working directory; it now loads that directory's skills, commands, and agents like `--add-dir` does at startup
* Fixed the main agent not being told when you resume a subagent you had stopped from its transcript view
* Fixed a crash when pasting ANSI-colored text (e.g. a CI log) into dialogs like `/feedback`
* Fixed `claude mcp add/remove` hanging or exhausting memory when the project's `.mcp.json` is a FIFO or a device-file symlink; it now fails fast with an actionable message
* Fixed unbounded memory growth when non-JSONL data is piped into `claude -p --input-format stream-json`; it now fails fast with a clear error
* Fixed backgrounding a turn (`←` or Ctrl+B) while a subagent or other tool was running occasionally making the background session treat that tool as rejected instead of re-running it
* Fixed Bash `Read()`/`Edit()` deny rules not applying to `< file` redirects and reader commands like `tac` and `egrep`; a deny rule on any argument or redirect target now refuses the command
* Fixed resuming or messaging a subagent whose transcript had grown past 5 MB (for example after reading many images) failing with "No transcript found"
* Fixed worktree-isolated sessions refusing Bash loops, `$VAR` reads, `"$(…)"` and heredocs that never touch git as "too complex to verify that it stays inside the worktree"
* Fixed `/model` and `/effort` showing a prompt-cache warning after rewinding a conversation back to empty
* Fixed prompt-cache misses on every turn in long screenshot-heavy sessions once images exceeded the per-request size cap
* Fixed the Edit permission prompt's diff view rendering emoji and multi-code-point characters with incorrect widths
* Fixed WebSocket MCP server connection failures being logged as "\[object ErrorEvent]" instead of the underlying error
* Fixed background sessions failing to open with "Couldn't start the background service" while another Claude Code process was downloading an npm update; the start now waits for it
* Fixed background commands that detach from their shell (for example under `timeout` or `setsid`) surviving a task stop or Claude Code exit
* Fixed Claude not being told when you stop a background command from the tasks panel or a connected client
* Fixed stopping a background subagent leaving its monitors running
* Fixed sandboxed git commands in a linked worktree losing write access to the repository's common `.git` directory after `cd` into a subdirectory
* Fixed Bedrock and Bedrock Mantle requests going silent during long hidden-thinking phases on Opus 4.7 and later, which let idle timeouts cut the connection; the stream now carries progress events
* Fixed launching Claude Code after a Claude apps gateway expired or revoked your session: it now says the session ended and offers `/login` instead of reporting a network error
* Fixed cloud sessions losing git/GitHub credentials for the rest of the session when the session's network proxy failed to start at launch; it now retries in the background and recovers
* Fixed leftover `cc-daemon-*` folders in the system temp directory after an interrupted background daemon start; the `cleanupPeriodDays` retention sweep now removes them
* Fixed Bash permission checks auto-approving certain `[[ ]]` conditionals that zsh parses differently from bash; these commands now prompt for approval
* Fixed the managed-settings approval prompt showing the generic warning instead of its telemetry wording when the settings also turn detailed tracing or raw API body logging off, or trace export on
* Fixed agent-team teammates in tmux/iTerm2 panes sometimes staying open after acknowledging a shutdown request
* Fixed the keyless Console sign-in ("Sign in with your Console account") not applying your organization's server-managed settings, and `/status` not showing the Organization for that sign-in
* \[VSCode] Fixed third-party provider deployments (Bedrock, Vertex, and others) still showing claude.ai-only features (remote sessions, dictation, usage) and calling claude.ai with a leftover login
* \[VSCode] Fixed the session list panel's usage meter staying blank after the panel loads; it now shows the last known usage immediately
* \[VSCode] Fixed the "Enable Remote Control for all sessions" toggle so turning it on or off applies to sessions that are already open, not only to new ones
* \[VSCode] Fixed screen reader announcements: a control character before a fence or heading no longer drops visible lines from speech, and bold markers spanning a heading are no longer mis-paired

**2.1.252**

August 31, 2026

* Fixed Bash commands failing with "task output swap refused (tasks dir moved or linked)" on some Macs
* Fixed "always allow" not saving in a project that has no .claude/settings.local.json yet
* Fixed Remote Control sessions hosted by Claude Desktop or VS Code stalling for minutes after a tool finished when the connection to claude.ai was degraded
* Fixed background task notifications with very large failure output (for example git errors on a full disk) making the conversation exceed the API request size limit

**2.1.251**

August 28, 2026

**Added**

* Added `PreModelSwitch` and `PostModelSwitch` hook events (block, confirm, or annotate a model switch); `SessionStart` resume hooks now receive session staleness and the estimated re-cache cost
* Added live streaming of a foreground subagent's tool calls and results to Remote Control clients (background subagents, the default, still show status only)
* Added a Spend limit bar to `/usage` and a `rate_limits.spend_limit` status line field for developers behind a Claude apps gateway with spend limits
* Added a per-session prompt-cache line to `/cost` (hit ratio, misses, tokens re-cached, warm/cold) and a matching `prompt_cache` object for status line scripts
* Added `attach`, `logs`, `stop`, `respawn`, and `rm` to `claude --help`; the `--resume` message for a running background session now names the exact `claude attach <id>` command

**Changed**

* Changed `/radio` to be available on Bedrock, Vertex AI, Foundry, and Claude Platform on AWS, and when telemetry is disabled
* Changed Claude in Chrome so browser actions always go through Claude Code's permission checks, including in sessions with telemetry disabled, which previously used the Chrome extension's own prompts
* Changed `CLAUDE_CODE_SUBAGENT_MODEL` to set the default subagent model rather than override everything: an agent definition's `model:` and an explicit per-spawn model now take precedence over it
* Changed the default commit trailer to `Co-Authored-By: Claude Code` when the active model isn't a recognized Claude model (e.g. third-party models behind a custom `ANTHROPIC_BASE_URL`)
* Changed the default model for seat-based Enterprise subscriptions to Opus 5, matching other premium plans
* Changed `/effort` to save your default effort level per model, so each model keeps its own setting when you switch
* Changed analytics to no longer turn off before sign-in solely because managed settings force gateway login (or cannot be read); they stay off once signed in to the gateway or via `DISABLE_TELEMETRY`
* Changed the footer PR badge on Bedrock, Vertex, and Foundry, and when telemetry is off, to call the GitHub API directly (via `gh auth token`, `GH_TOKEN`, or `GITHUB_TOKEN`) instead of `gh pr view`
* Changed how Bash command output files are created and read back when commands run in the sandbox, so a sandboxed command cannot redirect or replace them
* Changed plugin/LSP install suggestions and the auto-mode default offer to wait until you've sent or cleared what you're typing, so the Enter that sends your prompt can't answer them
* Changed server-managed settings that terminate sandbox TLS, route sandbox traffic through your own proxy, inject credentials, or weaken sandbox isolation to require approval before they apply
* Changed `ANTHROPIC_CUSTOM_HEADERS` from managed or project settings to require approval when it sets a credential, org/tenant, routing, or API-behavior header (e.g. `Authorization`, `Host`)
* Changed project-level `.claude/settings.json` `env` to no longer set `CLAUDE_CONFIG_DIR`, `CLAUDE_CODE_TMPDIR`, or `TMPDIR`/`TMP`/`TEMP`; set them in your shell, user, or managed settings instead
* Removed syntax highlighting for six rarely used languages (1c, gml, isbl, mathematica, maxima, sqf); the binary is 2.5 MB smaller
* \[VSCode] Changed the Remote Control banner to a footer pill (shown while Remote Control is on or has failed) that opens the session on claude.ai/code; turn it on or off with `/remote-control`

**10 improvements**

* Improved CPU usage during turns in interactive sessions by cutting redundant UI re-renders
* Improved install size: the native binary is about 5 MB smaller
* Improved cloud sessions: when the session's network proxy drops a connection during a Bash command, the tool result now names the host and reason instead of only "connection reset"
* Improved `/schedule` to explain that MCP servers configured in Claude Code can't be attached to cloud routines, instead of a bare "No MCP connectors" message
* Improved framing of messages from your own subagents: Claude is told the sender is a worker inside this session, not an unrelated Claude session
* Improved the prompt placeholder to read "Message @name…" while viewing a background subagent or fork transcript opened from the subagent panel or `/tasks`
* Improved sanitization of MCP server names in error messages, menus, and command results
* Improved Amazon Bedrock session start under `CLAUDE_CODE_PROVIDER_MANAGED_BY_HOST` (e.g. Claude Desktop): a session given a Bedrock model ID or ARN no longer waits for inference-profile discovery
* Improved the managed settings approval dialog to list only the settings that changed since you last approved them
* Improved retry when the model's tool call is malformed: the broken output is now dropped from the retry context, including on Bedrock, Vertex, and Foundry

**41 bug fixes**

* Fixed file tools (Read, Write, Edit) following a symlink swapped inside the working directory after the permission check, which could read or write outside the approved location
* Fixed plugin commands declared in a marketplace entry being able to point outside the plugin directory; such paths are now rejected with a path-traversal error
* Fixed project settings being able to enable detailed beta tracing or raw API body logging, and a lower-scope beta tracing endpoint bypassing an OTLP collector pinned by managed settings or a host app
* Fixed the Workflow tool reading (and quoting in errors) a `scriptPath` outside what the session may read before the permission check ran
* Fixed Grep and Glob not applying `Read(...)` deny rules to files reached through a symlinked search path
* Fixed conversations getting stuck on "text content blocks must be non-empty" errors after a turn where the model produced only thinking
* Fixed the first launch on a fresh install starting in default mode instead of auto mode for accounts whose startup default is auto mode
* Fixed Opus 5 requests failing with "effort … is not supported when thinking is disabled" when effort was xhigh/max and thinking was turned off; effort is now sent as `high` in that case
* Fixed replying to a message Claude Desktop delivered from another session: `SendMessage` to that session id now delivers through Claude Desktop instead of failing with "not reachable"
* Fixed TUI lag with many parallel subagents: per-second progress ticks now replace their predecessor instead of piling up in the transcript
* Fixed agent teams: a teammate's final answer not reaching the team lead — it now arrives in the idle notification instead of a content-free "available" notice
* Fixed background subagents being unable to reply to a message from an unnamed sibling or parent agent (`from` was the agent type, which is not an address)
* Fixed managed-settings `disableAutoMode` arriving mid-session not moving an already-running auto-mode session back to default mode
* Fixed a "switch to Opus 1M for 5x more context" tip that appeared even when the current Opus model already has a 1M context window
* Fixed Claude apps gateway sessions treating a stored Anthropic profile (e.g. a Console sign-in) as active: listing it in `/status` and retrying gateway 401s with it, though requests never use it
* Fixed cloud sessions telling Claude the model had changed when the host was only setting the session's initial model
* Fixed Remote Control reporting a failure when an organization's policy disables it; it now shows a single quiet notice instead
* Fixed `/mcp reconnect` on Remote Control showing a generic withheld-detail error instead of the real remedy when a server was disabled in another session
* Fixed `--input-format stream-json`: client-injected assistant tool calls sent without a message id were merged into the first one and their results lost, including when resuming older sessions
* Fixed session transcripts being silently overwritten when a directory change relocated a session onto an existing same-ID transcript
* Fixed background sessions and their subagents being unable to edit files inside a git worktree they created with `git worktree add`
* Fixed background sessions occasionally starting without any plugin skills (and staying that way) when another Claude Code process was refreshing the plugin marketplace at the same moment
* Fixed selecting text in an opened background session inside tmux over SSH: it now copies to the tmux buffer like a foreground session instead of falling back to OSC 52
* Fixed SDK and cloud sessions hanging indefinitely when an SDK MCP server's handshake acknowledgment was lost; the wait now times out after 70 seconds and marks only that server failed
* Fixed self-hosted runner leaving a stuck session's Bash tool processes running after the session was force-stopped
* Fixed `/usage-credits` for Team and Enterprise members whose admin set the org's usage-credit limit to \$0: it now offers to ask the admin instead of saying a cap was reached
* Fixed `--worktree --tmux` with a merge-request number on a gitlab.com origin trying a doomed GitHub-style fetch first instead of fetching the GitLab ref directly
* Fixed Ctrl+G failing with "Emacs quit unexpectedly" in background sessions for editors that open `/dev/tty`, such as `emacs -nw` and `micro`
* Fixed an `additionalDirectories` entry containing a null byte crashing startup, or breaking `/add-dir` and later settings updates when it came from an SDK host, IDE, or hook; it is now skipped
* Fixed the MCP server menu's copy shortcut: it now says how the sign-in URL was copied instead of always claiming success
* Fixed italic text (such as the session recap line) rendering as highlighted blocks in GNU screen and in tmux sessions using a `screen` terminal type
* Fixed `claude mcp add --header` and `claude mcp add-json` help text naming the wrong transports
* Fixed `claude ultrareview` and `/ultrareview` waiting the full 30 minutes when the cloud session fails to start; they now stop early and report the reason
* Fixed Bash permission checks auto-approving commands that assign an arithmetic expression to an integer shell variable (e.g. `OPTIND=1/0`, `RANDOM=2+2`); these now prompt for approval
* Fixed backgrounded sessions (`←`, `/background`, `--bg`) losing a Vertex/Bedrock gateway (`ANTHROPIC_*_BASE_URL` + `CLAUDE_CODE_SKIP_*_AUTH`) exported in the shell, so every request failed
* Fixed `claude --bg --model fable` on Max plans stopping to ask for usage credits while the interactive session on the same account still had Fable allowance
* Fixed the one-time "make auto mode your default" offer appearing in unattended sessions (e.g. agent-team teammate panes), where a stray keypress could accept it unread
* Fixed the managed-settings approval prompt re-appearing after signing in again to the same Claude apps gateway when the settings are unchanged
* Fixed disabled `/bug` and `/share` reporting that `/feedback` was disabled; tips, `/help`, and refusal messages no longer suggest `/feedback` when an org policy or env var turns it off
* Fixed cloud session creation advising GitHub setup after a transient GitHub connection failure — the message now says to retry instead
* \[VSCode] Fixed the sign-in screen's "Bedrock, Foundry, or Vertex" button opening the docs at the top of the page instead of the third-party provider setup section

**2.1.250**

August 28, 2026

* Bug fixes and reliability improvements

**2.1.248**

August 27, 2026

**Added**

* Added `--restricted` (or `CLAUDE_CODE_RESTRICTED=1`): removes the built-in tools that run commands or code and `WebFetch` (unless named in `--tools`), keeps file tools inside the working directory, refuses `bypassPermissions`, and ignores user, project and local settings files
* Added `experimental.cacheTtl` (`"5m"` or `"1h"`) to agent frontmatter: a per-agent prompt cache TTL used when no subagent TTL setting is configured
* Added `claude self-hosted-runner --client-label <label>` (or `SELF_HOSTED_RUNNER_CLIENT_LABEL`) to override the label the runner registers with (default: hostname)
* Added server-managed settings diagnostics: a startup warning when the settings fail to load, and a `/doctor` and `/status` line explaining a load failure or why they weren't fetched (Bedrock/Vertex/third-party provider, custom `ANTHROPIC_BASE_URL`)
* Added a warning in `/web-setup` when the GitHub CLI token lacks the `workflow` scope, since pushes to very large repositories can be rejected without it
* Added `/usage-credits` for Enterprise organizations billed through AWS Marketplace, self-serve Enterprise, and Enterprise trials, so members can request a higher usage limit from their admin
* Added cross-session messaging (`SendMessage` / `ListAgents`) between sessions on the same machine on Bedrock, Vertex, and Foundry, and when telemetry is disabled

**Changed**

* Changed shift+enter in the agent view dispatch input to insert a newline (matching the prompt); ctrl+enter now dispatches and attaches
* Changed `/loop`: self-paced dynamic mode and the no-prompt autonomous default are now always available, including on Bedrock/Vertex/Foundry
* Changed Anthropic telemetry export failures to log at debug level as `[Anthropic telemetry]` instead of `[3P telemetry] OTEL diag error`, so they are not mistaken for your OTel collector failing
* Changed cross-session messaging in Linux user namespaces: root-equivalent trust for unmapped owners is limited to canonical system directories
* Changed `SendMessage` from a subagent to another session: the result now notes that any reply is delivered to the parent session's conversation, not to the subagent

**5 improvements**

* Improved the Workflow tool's prompt footprint: its description is now about 1k tokens instead of 5.7k, with the script-writing reference moved into a bundled `workflow-authoring` skill
* Improved the prompt-footer PR badge to check GitHub less often while the pull request is unchanged; a push or a `gh pr` command still refreshes it right away
* Improved managed settings: client-side timeout, MCP startup-mode, and stream-watchdog env vars no longer trigger the settings-approval prompt
* Improved `/ultrareview <PR#>` to check before launch that the GitHub account connected to your Claude account can access the repository, and to explain how to fix it, instead of failing after the cloud session starts
* Improved cross-session messaging: falls back to a private per-user `/tmp` directory when the default one can't be used, and the notice and `/status` name the directory to fix

**32 bug fixes**

* Fixed a prompt-cache miss (and lost extended-thinking context) roughly once an hour in long sessions, caused by tool definitions being re-rendered after an OAuth token refresh
* Fixed the `ScheduleWakeup` tool definition changing between a session and its `--resume` when the account had entered usage overage, causing a full prompt-cache miss on the resumed session's first turn
* Fixed Claude Desktop and Cowork sessions disappearing after 30 days: the transcript cleanup now keeps desktop-written sessions while they are in the app (unless org policy manages retention); the new `desktopSessionCleanupPeriodDays` setting caps the exemption
* Fixed being sent to the login screen when another Claude Code process held the token refresh lock while the session token had expired; the request now fails with a retryable error instead
* Windows: Fixed the `claude agents` list not responding to the keyboard after detaching from a session, or when launched in a terminal tab left in win32-input-mode
* Fixed the recommended Console sign-in in `/login` failing with an OAuth error before showing a sign-in URL on machines where it can't be used (for example when `ANTHROPIC_API_KEY` or an API key helper is set); it now falls back to the API-key sign-in
* Fixed model names in `/model` and fast-mode switch notices to render as code, so suffixes like `[1m]` display literally instead of as a link
* Fixed `claude agents` skipping the workspace trust prompt when the `CI` environment variable is set
* Fixed `claude agents` crashing on launch when the PR-status cache held a malformed entry
* Fixed agent view resurrecting a weeks-old background session after the machine was off: such a session now shows as stopped at its real end, and opening it asks before resuming its saved conversation
* Fixed agent view sometimes opening an older conversation, and dropping the typed prompt, when starting a new session
* Fixed `claude agents`: opening a stopped session that you already resumed in another terminal no longer starts a second process on that conversation; the row now says it is open in a terminal
* Fixed `claude agents` and `claude rm` refusing to delete a session ("has commits that are not pushed anywhere") when its worktree branch was already merged into your checked-out default branch (e.g. local `main`) but not yet pushed
* Fixed background sessions waiting silently when a `PermissionRequest` or `PreToolUse` hook prints an invalid answer: the `claude agents` row now names the hook and the schema error
* Fixed hooks silently treating a stdout `{…}` object that isn't valid JSON as plain text; it's now reported as a hook error with the parse message
* Fixed `/mcp` listing a project `.mcp.json` entry that declares the claude.ai connector type under the trusted "claude.ai" heading; it now appears under its real scope
* Fixed MCP servers whose `headersHelper` supplies the `Authorization` header falling into OAuth discovery on a 401 instead of re-running the helper and retrying the call as documented
* Fixed `/login` to a Claude apps gateway hanging when the managed-settings security approval dialog was required
* Fixed gateway model discovery (`CLAUDE_CODE_ENABLE_GATEWAY_MODEL_DISCOVERY`) never running when `apiKeyHelper` is the only credential
* Fixed `claude logs` leaving mouse tracking, bracketed paste and the alternate screen switched on in the terminal it was run from
* Fixed the trust dialog's list of repo permission rules showing a garbled character when a long rule was cut off in the middle of an emoji
* Fixed the permission mode indicator staying hidden behind the "Press Ctrl-C again to exit" hint when you press shift+tab right after ctrl+c
* Fixed `/ultrareview` and locally seeded cloud sessions uploading uncommitted edits to `prod.env`-style and `*.tfvars` files, or to editor swap, temp, and backup copies of credential files (e.g. `key.pem.tmp`, `id_rsa.swo`); they now stay on your machine
* Fixed Remote Control sessions occasionally never showing a permission prompt or the latest messages on the connected device after the CLI silently reconnected
* Fixed cloud sessions occasionally failing at startup when the container's session credentials were not yet readable
* Fixed `claude remote-control` rejecting its own flags (e.g. `--spawn`, `--name`) when a global flag or a wrapper-injected option precedes the subcommand
* Fixed startup warnings (e.g. "N MCP servers need authentication") rendering one column right of the rest of the transcript
* Fixed a backgrounded worktree session losing its checkout: the background session now holds the worktree's lock while it runs, so cleanup and `git worktree remove` leave it alone
* Fixed @-mentions of other sessions not matching names typed with non-Latin characters (for example Korean entered through an IME)
* Fixed an invalid `crossSessionInbound` value being silently ignored: it now warns and holds cross-session messages (user settings) or refuses them (managed settings) until fixed
* Fixed rate-limit, usage, and fast-mode messages telling you to run `/usage-credits` when that command isn't available for your organization (e.g. hidden with `DISABLE_EXTRA_USAGE_COMMAND`)
* \[VSCode] Fixed a chat tab getting stuck on "No conversation found" when its session was never saved; it now starts a new conversation instead

**2.1.247**

August 26, 2026

**Added**

* Added the `SendFeedback` tool: when something goes wrong in a session, Claude can draft a feedback report for you to review and send from `/feedback` (turn off with the `feedbackDrafts` setting)
* Added `{id, text, cooldownSessions, priority}` entries, `tipsFile`, and `label` to `spinnerTipsOverride`, so organizations can rotate their own tips alongside the built-in ones
* Added a tip on Bash permission prompts pointing to auto mode, with a one-keystroke "Yes, and switch to auto mode" option
* Added `/claude-api cost-optimize` to profile an existing project's Claude API spend and work through cost levers (caching, token hygiene, batch, effort, model choice) one measured change at a time

**Changed**

* Updated the `/claude-api` skill with Admin API coverage (organization members, invites, workspaces, API keys, rate limit reports, workload identity federation, CMEK)
* Changed Sonnet 5's default auto-compact window to its full 1M context, so sessions on the 1M window now auto-compact at about 967K tokens instead of about 934K
* Changed cross-session peer messages to collapse by default to a one-line `Message from @<sender>: <first line>` preview; Ctrl+O expands the full body
* Changed terminal hyperlinks in rendered markdown: link targets that point at a network or automounter path, contain a control character, or lead with an invisible character now render as plain text
* Changed the prompt-footer PR badge to skip its GitHub re-check on terminal refocus when the last check is under a minute old
* Changed analytics to stay off from startup, not only after login, when managed settings force gateway login or a custom OAuth deployment is configured
* Changed Claude apps gateway sign-in requests to identify Claude Code (a `surface=claude_code` device-authorization parameter and a `claude-code/<version>` User-Agent)
* Changed organization sign-in enforcement to exit at start when the administrator's managed settings cannot be read, even if host-supplied or per-user Windows registry settings exist

**Improved**

* Improved plugin marketplace hardening: names containing control or invisible characters are rejected, and marketplace-supplied text in `/plugin` and `claude plugin` output is escape-safe
* Improved Bedrock, Vertex, and Foundry sessions (and any with telemetry disabled): Claude is now told when a configured MCP server failed to connect, instead of concluding its tools don't exist

**19 bug fixes**

* Fixed fast arrow-key + Enter sequences acting on the row above the one you navigated to in history search, `/config`, `/mcp`, `/skills`, background tasks, and `/model`
* Fixed sub-agents dying on a first-call model 404: they now use the session's fallback model chain, and the error returned to the parent includes the error type, status, request id, and model
* Fixed a hook or background agent that printed megabytes of error output being able to overflow the conversation and wedge the session on "Prompt is too long"
* Fixed Ctrl keyboard shortcuts not firing under non-Latin (e.g. Cyrillic) keyboard layouts in kitty-protocol terminals
* Fixed text like `<35;150;7M` being inserted into the prompt when a mouse report arrived split across reads right after the escape prefix
* Fixed the Bash sandbox's after-command cleanup deleting a dotfile-managed `~/.claude/settings.json` symlink (nix/home-manager, stow) when it is repointed outside the sandbox's writable area
* Fixed `/terminal-setup` overwriting your entire Zed `keymap.json` instead of merging in its keybinding
* Fixed `/rename` silently confirming when the session registry could not be updated; it now says other sessions may still show the old name
* Fixed `/compact` and "Summarize from here" in sessions started with `--agent` summarizing under the default system prompt instead of the conversation's own
* Fixed a background session showing "opening…" forever in `claude agents` after its terminal host process died; the row now fails within seconds with the reason, and Enter restarts it
* Fixed unbounded memory growth when a hook's or background task's output file could not be written; the file now notes where output was lost
* Fixed `/install-github-app` over SSH: the copy shortcut now says how the sign-in URL was copied instead of always claiming success, and the URL appears immediately when no browser can open
* Fixed shell commands carried over from the foreground logging an internal error or showing a misleading `[exited with code -1]` line when they finish in background sessions
* Fixed a version-less marketplace plugin's live cache directory being deleted and recreated on a second-scope install, which could disrupt a running session using it
* Fixed Remote Control sessions started with `/remote-control` not reporting the working-tree diff to connected clients
* Fixed self-hosted runner sessions reporting `running` before Claude Code had started, which could trigger a premature "Claude is waiting for your input" notification from the Claude desktop app
* Fixed first-run setup exiting with "Unable to connect to Anthropic services" when managed settings configure Claude apps gateway sign-in and Anthropic endpoints are unreachable
* Fixed cloud sessions (Claude Code on the web, desktop and mobile apps) sometimes showing the previous permission mode when you switch modes right after sending a message
* Fixed cloud sessions going silent when the session's container restarts between turns while a background agent, shell, or monitor is still running — the resumed session now reports the lost work

**2.1.246**

August 25, 2026

**Added**

* Added a startup warning for Bash allow rules with a wildcard before the subcommand (e.g. `Bash(git * main)`), since they also match options inserted before the subcommand
* Added an Auto mode tab to `/permissions` for viewing and editing auto mode classifier rules
* Added the turn's completion time to the end-of-turn duration line, e.g. `✻ Sautéed for 23s · done 6:05 PM`

**Changed**

* Changed `/code-review` so Claude can also start it on its own on Bedrock, Vertex AI, and Foundry, through the Claude apps gateway, and when telemetry or non-essential traffic is disabled
* `/goal`: Changed idle sessions to start at most three check-ins on long-running background work per goal; your next message allows three more
* Changed `claude install` and `claude update` to defer a pending managed-settings consent prompt to the next interactive session instead of prompting mid-command
* Changed OpenTelemetry plugin events for plugins synced from claude.ai: `plugin_id_hash` now reflects the plugin's real marketplace, and `enabled_via` is `admin-install` for admin-installed plugins

**5 improvements**

* Improved `/cd`: the new directory's project settings, hooks, `.mcp.json` servers (behind the usual approval prompt), skills, and agents now take effect right after the move instead of on `--resume`
* Improved Bash tool latency on bash shells by replaying snapshot functions without a base64 subshell per function
* Improved subagent results: a subagent that stops at its `maxTurns` limit now returns its output marked as partial, with a hint to continue it via `SendMessage`, instead of appearing finished
* Improved non-interactive sessions (`-p`, SDK, cloud sessions) to automatically continue a response cut off mid-stream by a server error, connection loss, or stall instead of ending with an error
* Improved attribution of usage telemetry to your organization for workload identity federation sessions, events sent while `apiKeyHelper` runs at startup, and after a login token expired while idle

**49 bug fixes**

* Fixed fullscreen mode showing a blank transcript after resizing the terminal and jumping to the bottom until the next keypress
* Fixed a severe transcript slowdown when a diff contained a very long single line (e.g. a base64 string); such lines now render truncated with a marker
* Fixed erratic fullscreen scrolling when positioned at an earlier message, including jump-to-bottom getting stuck mid-transcript
* Fixed background sessions failing to open after 45 seconds when Claude Code's starting directory had been deleted, the machine had slept, or the host is slow to start processes
* Fixed background sessions failing to open with "Couldn't start the background service … EACCES" when another Claude Code process was re-installing the npm package at that moment
* Fixed markdown rendering being disabled for a whole message when its first 500 characters contained no markdown, and for `+`/`N)` lists and setext headings
* Fixed MCP tool calls interrupted by an incoming message in headless/remote sessions being reported to the model as "completed with no output" instead of an explicit interrupted error
* Fixed MCP tool arguments being sent as JSON strings when the parameter's schema is empty (`{}`), instead of their real type
* Fixed a command interrupted mid-run showing as "Ran 1 shell command" with no sign it was cut
* Fixed pressing ← or running `/background` during a dynamic workflow restarting its finished subagents; it now asks first and says how many subagents would restart
* Fixed opening a just-started session in `claude agents` while its worker was still booting (common on Windows) stopping it with "was stopped while the respawn was in flight"
* Fixed `claude agents` listing a backgrounded named session twice; backgrounding the same conversation again now numbers the new row (e.g. `my-session (2)`)
* Fixed the background retention sweep removing git worktrees under `.claude/worktrees/` that you created yourself when an old background-session record pointed at them
* Fixed auto mode tool calls being denied as "temporarily unavailable" on very large sessions by scaling the safety-check deadline with prompt size
* Fixed the plugin cache creating duplicate SHA-named directories for the same plugin
* Fixed plugin skills whose frontmatter `name` already includes the `<plugin>:` prefix showing it doubled in the slash menu (e.g. `/plugin:plugin:skill`)
* Fixed `claude plugin update` failing for an installed plugin given its bare name (only the fully-qualified name worked)
* Fixed plugin installation failing when `plugin.json` was saved with a UTF-8 byte-order mark (BOM)
* Fixed `/reload-plugins` reporting 0 skills for plugins that define skills under `skills/*/SKILL.md`
* Fixed hook error messages showing a literal `${CLAUDE_PLUGIN_ROOT}` instead of the resolved plugin path
* Fixed `/rename` replacing the theme's prompt border color (including a custom theme's `promptBorder`) with the default cyan; the border now keeps your theme's color unless you pick one with `/color`
* Fixed custom theme diff colors (`diffAdded`/`diffRemoved` and their dimmed variants) being ignored in diffs and the `/theme` preview
* Fixed a `keybindings.json` binding with an unknown action name silently deadening that key; it is now skipped so the default binding keeps working, and a warning is logged under `--debug`
* Fixed `/stats` activity heatmap showing each day's activity one cell off (Sunday's count under Monday) in timezones east of UTC
* Fixed `/fork` from an already-forked or backgrounded session starting the new session with an empty conversation
* Fixed prompts beginning with `/--` (e.g. Lean doc comments) being rejected as an unknown slash command instead of being sent to Claude
* Fixed the `@` file picker staying open after the typed text stopped matching a real path
* Fixed the status line's cost and duration resetting to zero after navigating to the agents view and back
* Fixed fullscreen mode moving keyboard focus onto the control under the pointer when you clicked the terminal window only to bring it back into focus
* Fixed path completion failing when the completion token or working directory contained a null byte
* Windows/macOS: Fixed headless sessions not cleaning up stale entries in `~/.claude/sessions` left by sessions that exited uncleanly
* Fixed the UI stopping with a render error on the first tool call when a third-party Anthropic-compatible endpoint (`ANTHROPIC_BASE_URL`) streams a `tool_use` block without an `id`
* Fixed the Write tool reporting "Out of memory" or freezing for a long time after overwriting a very large existing file, even though the file had been written
* Fixed `claude plugin install <name>` exiting silently (or hanging in a terminal) instead of reporting an error when `~/.claude/plugins/known_marketplaces.json` is empty or corrupted
* Fixed resumed sessions failing every turn with a 400 when the saved history contains tool blocks the Anthropic API does not accept (typically written by a third-party API proxy)
* Fixed `curl -fsSL https://claude.ai/install.sh | bash` failing with "Raw mode is not supported" for some Team/Enterprise users with server-managed settings
* Fixed sessions that ended in plan mode resuming outside plan mode in the VS Code extension, and in `claude -p --continue`/`--resume` with a permission prompt tool, when no permission mode was set
* Fixed the `Notification` hook not firing while the sandbox "Network request outside of sandbox" permission prompt is waiting
* Fixed Bash permission checks to always require approval for malformed commands with a dangling `&&` or `||` operator
* Fixed `--strict-mcp-config` sessions prompting to approve `.mcp.json` servers they would never load, which left background sessions waiting at startup
* Fixed telemetry and metrics requests to Anthropic carrying the API key configured for a third-party gateway (`ANTHROPIC_BASE_URL`); a credential is now only sent to its own host
* Fixed a visible API error on the first prompt after idle when `apiKeyHelper` returns short-lived JWTs: an expired cached token is now refreshed before sending, and 401/403 auth errors retry quietly
* Fixed memory growing with session length in the fullscreen and Ctrl+O transcript views: each rendered message row no longer retains a full copy of the transcript-wide tool lookups
* Fixed `/ultrareview` runs and cloud sessions launched at the same time from one repository (e.g. from several worktrees) sometimes starting with another launch's uncommitted changes
* Fixed the task progress count (e.g. `3/5`) shown for background cloud sessions such as `/autofix-pr` occasionally missing a task
* Fixed Remote Control sessions keeping their placeholder name in claude.ai and the Claude app until the second prompt; the auto-generated title now appears after the first prompt
* Fixed MCP tools marked `requiresUserInteraction` still offering "Yes, and don't ask again" in their permission prompt; the option wrote an allow rule the tool then ignored
* Fixed the self-hosted runner ending its live sessions or exiting when a work-poll response is malformed (e.g. an intercepting proxy's HTML page); it now retries the poll
* Fixed the command sandbox's filesystem configuration not respecting `--setting-sources`

**2.1.245**

August 25, 2026

* Fixed a crash on startup on Linux distributions that ship glibc 2.44 (for example Arch Linux, CachyOS and Fedora Rawhide)

**2.1.243**

August 25, 2026

**Added**

* Added a Loops breakdown to `/usage`: per-loop run count, total tokens, tokens per run, and last run, so runaway or chatty `/loop` tasks are easy to spot
* Added `modelPicker` setting: curate the `/model` picker with an ordered, labeled list of models (any id spelling, including Vertex/Bedrock ids), appended to or replacing the built-in lineup
* Added `promptCacheTtl` and `subagentPromptCacheTtl` settings so API-key and cloud-provider users can keep a 1-hour prompt cache on the main conversation while subagents stay at 5 minutes
* Added `modelPricing` managed setting so an organization's contracted per-model rates and discount multiplier are used for `/cost`, the status line, and telemetry cost figures instead of list price
* Added a keyless sign-in under `/login` → Anthropic Console: "Sign in with your Console account" (recommended) alongside creating an API key, so organizations that don't allow API keys can sign in
* Added a `Skipped sources` line to `/status` that lists managed settings sources (for example `managed-settings.json`) present but not applied because a higher-precedence managed source is active
* Added a `managed` marker in `/mcp` and `/plugins` on claude.ai connectors whose authentication is managed by your organization
* Added a tip pointing claude.ai users who haven't connected GitHub for Claude Code on the web to `/web-setup`
* Added a `/status` line showing whether GitHub is connected for Claude Code on the web (Pro/Max), pointing to `/web-setup` when it isn't
* Added the model (and effort level) each subagent ran on to `/tasks` and the agent detail dialogs

**Changed**

* Changed the sandboxed Bash tool prompt to no longer list allowed network hosts, so Claude attempts requests (and you can approve new hosts) instead of assuming unlisted hosts are blocked
* Updated the `/model` picker and the bundled `claude-api` skill to show Sonnet 5's $2/$10 per Mtok pricing as its standard list price rather than a limited-time promo
* Changed computer use on macOS so clicking the desktop, Dock, or a Finder window requires granting Finder via the access dialog, like any other app
* Changed `/model`, `/fast`, and `/effort` to also run immediately instead of queueing until the turn ends on Bedrock, Vertex, and Foundry and when telemetry is disabled
* Changed the cross-session messaging inbox socket to close connections that send no complete line within 30 seconds; scripts posting to it should connect once their data is ready

**12 improvements**

* Improved startup time: sandbox and MCP bring-up no longer block the first frame, bare launches skip subcommand registration, and workflow discovery, settings, and trust-store work is cheaper
* Improved native install and auto-update download size: the binary is now zstd-compressed (about 75 MB instead of 340 MB on Linux x64)
* Improved attribution of usage telemetry to your organization for sessions that authenticate with `ANTHROPIC_AUTH_TOKEN` directly against the Anthropic API, so its data-handling settings apply
* Improved native binary size: about 2 MB smaller by storing the bundled skill and prompt text more compactly
* Improved memory usage of native builds: code is now loaded on demand instead of keeping the whole bundle resident (roughly 40–70 MB less memory per session)
* Improved peak memory usage in long-running sessions (the runtime now garbage-collects sooner as the heap grows)
* Improved `/login` over SSH: the sign-in URL appears immediately, pressing `c` reports how the URL was copied instead of always claiming success, and a hint explains how to select text in fullscreen
* Improved the error when effort `xhigh`/`max` is used with thinking turned off: it now names the level, the setting that disabled thinking, and `/effort high` as the fix
* Improved `/loop`: consecutive wake-ups where Claude has nothing to do now fold into a single line in the terminal instead of printing each one
* Improved the notice when resuming a conversation whose Remote Control is held by another terminal: it now says sessions on other machines can't be seen from, or reach, this one
* \[VSCode] Improved history trimming in long sessions: older tool-activity rows are dropped first so your messages and Claude's replies stay visible
* \[VSCode] Improved attribution of the extension's own usage telemetry to your organization when you are signed in with a Claude account, so its data-handling settings apply

**33 bug fixes**

* Fixed remote MCP servers in non-interactive (`-p`) and SDK sessions never recovering after a dropped connection; they now reconnect automatically or report as failed
* Fixed MCP server sign-in started from the desktop app failing with "Invalid redirect URI" on servers that support client ID metadata documents (for example Linear)
* Fixed auto mode staying unavailable at startup when a temporary server-side disable was cached and later flag fetches failed
* Fixed auto mode tool calls being denied as "temporarily unavailable" after about a minute of waiting when the API was briefly overloaded and asked the client to retry
* Fixed the `/model` picker silently ignoring an Ultracode selection; picking Ultracode now applies it to the current session
* Fixed `/resume` only listing the 50 most recent sessions; the picker now loads more as you scroll
* Fixed cloud sessions resuming after a mid-turn restart with a pending hook or background-task notification re-sent as the prompt instead of the normal continuation message
* Fixed cross-session messaging silently turning off inside user namespaces and rootless containers after the 2.1.232 socket-directory hardening
* Fixed text that hangs outside its container (for example the sign-in URL in `/login`) losing its leading columns when another part of the screen repaints
* Fixed `spellcheck` not underlining a misspelled word typed directly after an emoji
* Fixed background subagents not waking when their last background Bash task completes
* Fixed sessions going silent for 10+ minutes when the Anthropic API never starts a response: the request now times out after \~3 minutes, retries once, then shows `API Error: No response from API`
* Fixed auth, model-availability, and other client-generated error messages rendering like model output instead of as error lines
* Fixed workload identity federation in CI: processes in one job share the exchanged token instead of re-exchanging the single-use token; a rejected exchange fails fast with the server's message
* Fixed server-managed `companyAnnouncements` not showing at startup in a session that began with signing in (for example the first launch after `/logout`)
* Fixed hook `if` conditions like `Bash(cat *)` firing on unrelated Bash commands when the command contained `$()` or backtick command substitution followed by more arguments
* Fixed plugin dependencies declared with a `marketplace` field never resolving when both plugins are loaded together via `--plugin-dir`
* Fixed `/reload-plugins` keeping the LSP tool after the last LSP plugin is disabled; it now also warns before an LSP plugin change that would re-read the conversation
* Fixed `--agents` silently ignoring invalid JSON or invalid agent definitions; it now exits with a clear error, like `--mcp-config`
* Fixed `/status` showing "Found invalid entries in: ." with no filename when `~/.claude.json` has an invalid MCP server entry
* Fixed `/clear` removing the `/rename` session name from the prompt bar even though the name was kept for the new session
* Fixed Ctrl+R history search and up-arrow history breaking when `~/.claude/history.jsonl` contains a malformed entry
* Fixed Ctrl+\[ not leaving vim INSERT mode in terminals that encode modified keys (modifyOtherKeys / kitty protocol)
* Fixed the local IDE connection being routed through `HTTPS_PROXY` (and sometimes failing) when `localhost` was listed in `NO_PROXY` but not lowercase `no_proxy`; both casings are now honored
* Fixed sandbox network-violation details being dropped from the Bash tool result when the blocked command still exited 0 (for example `curl` printing the proxy's 403 page)
* Fixed the status line `rate_limits` fields and `/usage` still showing a rate-limit window's pre-reset usage percentage after the window reset while the session was idle
* Fixed `claude --teleport <session>` exiting on uncommitted changes instead of offering to stash them and continue, as the session picker already does
* Fixed `/web-setup` repeatedly asking you to log in when an older GitHub CLI (without `gh auth token`) was already authenticated
* Fixed Claude in Chrome losing its connection to Claude Code after an auto-update cleaned up the version it was set up with; the native host now launches via the stable `claude` launcher
* \[VSCode] Fixed sessions started before feature flags were first fetched (for example right after install) opening in the default permission mode instead of auto mode or your configured default mode
* \[VSCode] Fixed Focus view sections you expanded collapsing on their own during subagent tool activity
* Fixed `claude remote-control` exiting and stranding attached Remote Control sessions when the server drops its environment mid-session; it now recovers
* Fixed Remote Control sessions served by `claude remote-control` sometimes getting stuck after it was stopped and restarted, for Team and Enterprise members without an admin or owner role

**2.1.241**

August 23, 2026

* Bug fixes and reliability improvements

**2.1.240**

August 22, 2026

* Bug fixes and reliability improvements

**2.1.239**

August 21, 2026

**Added**

* Added the one-time fullscreen renderer offer on Bedrock, Vertex, Foundry and other previously excluded setups; new installs there now start in fullscreen
* Added `/claude-api upgrade` to migrate Python projects from `anthropic` 0.x to 1.x, and updated the skill's Python reference for 1.x (timeouts use `anthropic.Timeout`, not `httpx.Timeout`)

**Changed**

* Cost estimates (`/cost`, status line, `--max-budget-usd`) now include the 1.1× US-only-inference premium for data-residency workspaces
* Cloud sessions: plugins synced from claude.ai now show as `name@synced`, work with `claude plugin enable/disable <name>@synced`, and never override a same-named plugin you installed
* Alpine/musl builds: native image paste, clipboard, and audio-capture add-ons now load (musl-built binaries instead of glibc ones refused by the runtime)
* The usage-limit message shown when your monthly spend limit is already used up now also says when your session or weekly limit resets
* Long file paths on tool-use rows now truncate in the middle to stay on one line
* Remote sessions keep sending keep-alives while a long `SessionStart` or `Setup` hook runs, so the container is not idle-reaped mid-hook
* `/goal`: repeat check-ins on long-running background work now back off (30 min, then 1 h, then every 2 h) instead of repeating every 30 minutes
* `/goal`: resuming a session from the `claude --resume` picker now restores its active goal
* `ListAgents` now tells a session its own name (the one peers use to message it), and `SendMessage` to your own name says so instead of "no agent named …"
* `ListAgents` and `/list-agents` now list your live teammates (previously only subagents and other sessions appeared, so a reachable teammate looked absent)
* `keybindingFlavor: "readline"` now also matches Bash for word keys: Alt+F and Ctrl/Option+→ stop at the end of the word, Alt+D deletes to it (Ctrl+Y pastes it back), and punctuation separates words
* Persistent retry mode (`CLAUDE_CODE_RETRY_WATCHDOG`) now fails immediately on organization spend-limit and out-of-credits errors instead of waiting indefinitely for a reset
* Claude in Chrome: `/clear` now closes the session's Chrome tab group, and empty groups are closed on `/resume` and when Claude Code exits
* Remote sessions: images uploaded from mobile now include their saved file path, so Claude can copy them into files it creates
* Claude Code on the web: requests from Bash and other tools to non-API anthropic.com hosts (e.g. www, docs) now go through the session's network proxy, so your environment's allowed domains apply
* Remote Control: clearer message and `claude doctor` wording when Remote Control isn't enabled for your account
* Windows: cross-session messaging is now available, so Claude Code sessions across your machines can message each other with `SendMessage` and find each other with `ListAgents`, as on macOS and Linux
* \[VSCode] "View usage" in the usage-limit banner now sits inline with the warning text instead of floating mid-banner

**Improved**

* Improved the reminder shown after compaction so a skill's original arguments are not re-run as a new request

**38 bug fixes**

* Fixed Bedrock streaming behind proxies that strip the response Content-Type header, which silently doubled billed API calls by re-running every turn non-streaming
* Fixed Claude Code hanging at startup behind an HTTPS proxy when using Bedrock with an SSO profile and `awsAuthRefresh` — the credential pre-check now honors `HTTPS_PROXY`
* Fixed a raw crash dump when starting Claude Code from a directory that no longer exists; it now prints a clear message
* Fixed Edit and Write calls pausing for about 5 seconds in JetBrains IDE terminals when the Claude Code plugin is connected
* Fixed a race where pressing Esc with a prompt queued could let the next turn finish early, leaving the session idle while Claude was still working and letting a later resubmit repeat actions
* Fixed WebFetch retaining expired page content in memory for the whole session instead of the intended 15 minutes
* Fixed cloud sessions (Claude Code on the web, desktop and mobile apps) resuming out of plan mode after an idle worker restart
* Fixed MCP elicitation forms taller than the terminal being clipped in fullscreen mode: the form now fits the window, with hidden fields reachable by scrolling and Accept/Decline always visible
* Fixed remote MCP servers staying failed after a transient 5xx on a mid-session reconnect in cloud sessions or via SDK `setMcpServers()`
* Fixed custom session titles disappearing from `/resume` after more than \~64 KB of conversation was written following the rename
* Fixed `claude -c`/resume picking up sessions from a different directory whose path differed only by characters like `_`, `-`, or `.`
* Fixed `/resume` and the agents view showing a session as recently changed (and reordering it) when only its file was touched or it was merely reopened
* Fixed `/resume` in all-projects mode telling you to `cd` into a deleted directory (e.g. a removed worktree); such sessions now resume in the current directory
* Fixed the `dark-ansi` theme rendering expanded tool results in fullscreen mode with text the same color as the background
* Fixed the fullscreen renderer prompt reappearing on every launch when it could never be answered; it now stops after being shown on three launches
* Fixed `.worktreeinclude` patterns starting with `**/` silently matching nothing when the target lived in a gitignored directory
* Fixed agents, skills, and commands whose `.md` file starts with a UTF-8 BOM being silently ignored
* Fixed `/insights` echoing literal `<message>` tags in its response on some models
* Fixed marketplace `metadata.pluginRoot` having no effect: bare plugin source names now resolve under it as the docs describe
* Fixed mouse movement in browser-based terminals inserting text like `"35;150;7M"` into the prompt when a mouse report arrived split across writes
* Fixed custom theme overrides for the effort/ultracode status badge colors being ignored
* Fixed OpenTelemetry trace fragmentation: tool executions deferred by a `PreToolUse` hook now resume in the original turn's trace instead of starting a new trace
* Fixed vim mode in the agent view: Escape now switches to NORMAL mode and keeps your text instead of clearing the prompt
* Fixed the `selection:copy` keybinding silently dropping a text selection that had been extended with Shift+Arrow keys
* Fixed the `/voice` startup tip still appearing after voice dictation was enabled via the `voice.enabled` setting
* Fixed shell-mode (`!`) Tab completion dropping the `./` from a `./script` path, which left a command the shell couldn't run
* Fixed fullscreen mode answering a permission prompt or pressing a button when you clicked the terminal window only to bring it back into focus
* Fixed slash-command panels (e.g. `/config`, `/model`) in fullscreen mode covering the latest messages; the conversation now stays pinned above the panel
* Fixed the `/workflows` detail dialog overflowing the terminal and losing its header off-screen when opened while Claude is still responding
* Fixed the Linux sandbox making a nonexistent `.git/config.worktree` unreadable, which broke every sandboxed git command in repos with `extensions.worktreeConfig` set
* Fixed hooks failing with "posix_spawn ENOENT" after the session's working directory was deleted; they now run from the project root or home directory instead
* Fixed `claudeMdExcludes` not excluding a symlinked `.claude/rules` file when the pattern names the rules directory or the symlink rather than its target
* Fixed runaway session-title syncing to Remote Control when two Claude Code processes shared one background job's state (2.1.232 regression); title updates are now deduplicated and rate-limited
* Fixed sessions whose title starts with `/` being unaddressable by `SendMessage` and shown as "(untitled)" in `ListAgents`
* Fixed Ctrl+W, Ctrl+U, Ctrl+K, Option+Backspace, Option+D and vim `df`/`dt` leaving a broken `[Pasted text #N]` placeholder when the cursor was inside it
* Fixed masked (password-style) inputs such as the login code field letting their text be pasted back with Ctrl+Y elsewhere or saved to prompt history when cleared with double Esc
* Fixed Ctrl+Backspace deleting one character instead of a word in search boxes
* Fixed a request rejected by an organization policy check being re-sent before the rejection was shown

**2.1.238**

August 20, 2026

**Added**

* Added a `keybindingFlavor` setting: set it to `"readline"` to make Ctrl+W in the prompt delete back to the previous whitespace, as in Bash; the default (`"classic"`) is unchanged
* Added `claude self-hosted-runner --defer-shutdown-max-min <minutes>`: on SIGTERM, keep serving attached sessions, park what is left after that many minutes, then exit
* Added `claude self-hosted-runner --proxy-authorization-command` / `--proxy-authorization-file` for egress proxies that require a freshly issued `Proxy-Authorization` header on every connection

**Changed**

* Plugin marketplaces: `headersHelper` on a url marketplace or a catalog entry runs a command that mints HTTP headers (e.g. a short-lived token) for catalog and same-origin archive fetches
* A catalog entry's `headersHelper` runs only when you install or update that plugin, after its command is shown; `claude plugin install/update` ask `[y/N]` (or pass `-y`)
* Cross-session messaging: sending to a session on this machine that refuses inbound messages (e.g. `crossSessionInbound: "refuse"`) now reports "refused" to the sender instead of a silent success
* Cross-session messaging: a session whose inbox drops your messages (rate limit or full queue) now tells your session, instead of the messages vanishing silently
* Updated the bundled `claude-api` skill for the Managed Agents Aug 19 release: web search/fetch domain settings and memory stores on self-hosted sandboxes
* Changed Ctrl+L and Cmd+K in fullscreen to always just repaint — the double-press `/clear` shortcut was removed, and 1-row nvim terminals no longer trigger automatic `/clear` loops
* Changed `claude mcp list` and `claude mcp get` to show disabled servers as `⊘ Disabled` instead of connecting to them for a health check
* MCP `headersHelper` in a project `.mcp.json`, and inline MCP servers in project or `--add-dir` agent files, now require that folder's trust dialog to have been accepted (also under `claude -p`)
* MCP `headersHelper` from a project `.mcp.json`, plugin, or agent file runs without inherited credential env vars; user, managed and claude.ai-scope helpers now run from the Claude config dir

**Improved**

* Improved startup: bare `claude` starts sooner on macOS
* Improved Bash tool permission checking for zsh-specific syntax in shell conditionals
* Improved Remote Control connection resilience: brief HTTP 403 refusals from a network edge, VPN, or proxy are now tolerated for up to 3 minutes, with the refusing party named when a block persists
* Improved startup responsiveness: the automatic update check now runs about 10 seconds after launch instead of competing with startup for CPU

**23 bug fixes**

* Fixed unbounded memory growth in long interactive sessions: subagent tool results are now released once they leave the recent display window
* Fixed custom, project, and plugin output styles drifting back to the default voice mid-session
* Fixed `CLAUDE_CODE_ENABLE_PROMPT_SUGGESTION=true` not keeping prompt suggestions on when your account is near, but not over, its usage limit
* Fixed worktree-isolation Bash refusals telling you to remove a redirect when the command had none
* Fixed self-hosted runners occasionally being removed by the server after a single slow or lost poll request, handing their healthy session to another runner
* Fixed MCP elicitation dialogs showing nothing for URLs longer than 4,096 characters, and permission prompts dropping the "don't ask again" option when the project path didn't fit the terminal width
* Fixed leftover `/tmp/claude-*-cwd` files when a Bash command is killed, times out, or is interrupted
* Fixed held Backspace being ignored on terminals that send Ctrl+H for Backspace when keystrokes arrive in large bursts (slow SSH/mosh links)
* Fixed text-wrapping in permission prompt diffs: lines containing wide multi-code-point characters (such as emoji) or tabs are no longer clipped
* Fixed killing a suspended (Ctrl+Z) session sometimes leaving the terminal in bracketed-paste mode with the cursor hidden
* Fixed stdio MCP servers receiving a `server/discover` request before `initialize`, forcing lazy servers to start their backend on every session open
* Fixed a proxy's refusal of a connection being reported as a generic network error instead of naming the proxy
* Fixed the `/model` and `/effort` cache-miss warning appearing when the prompt cache had already expired
* Fixed per-task Stop from the Remote Control tasks panel doing nothing on CLI-hosted sessions
* Fixed remote sessions exiting when a client delivered a user message without a valid role
* Fixed Remote Control sessions started by `claude remote-control` inheriting session-scoped environment variables from the launching shell
* Fixed a Remote Control session whose process crashed staying unavailable until `claude remote-control` was restarted; it can now be reused when you next message it
* Fixed Remote Control messages sent from the web or Desktop while Claude is mid-turn disappearing from the transcript after the turn finishes
* Fixed Remote Control model picks made on a phone or web not updating the model shown in the terminal
* Fixed Remote Control disconnecting with "login expired" when a brief network hiccup delays renewing your sign-in; it now retries and stays connected
* Fixed Remote Control reporting a failed reconnect on sign-out; signing out now ends the session with a clear message
* Fixed `ListAgents`/`SendMessage` reporting "Remote Control is not connected" in sessions run by `claude remote-control` (server mode) or Desktop/IDE hosts; they now list and reach Remote Control peers
* Fixed `ListAgents` and `SendMessage` exposing the idle worker that the agent view pre-warms for your next background session; it now appears only once a task claims it

**2.1.237**

August 20, 2026

* Fixed prompt caching for sessions using an LLM gateway or custom base URL
* Added a built-in "Concise" output style: Claude leads with results and skips preamble and narration, while doing the work just as thoroughly. Select it under Output style in /config.

**2.1.236**

August 19, 2026

**Added**

* Added `ANTHROPIC_DEFAULT_MODEL` environment variable: sets the model new sessions start on, while a `/model` pick still overrides it and persists across restarts (unlike `ANTHROPIC_MODEL`)
* Added `notify_when_idle` to cross-session `SendMessage`: ask another Claude Code session on this machine to send one notice when it next goes idle — opt-in, one-shot, no polling (macOS and Linux)
* \[VSCode] Added screen reader support for the transcript: live announcements for replies, permission requests, errors, and status changes, plus per-turn heading navigation

**Changed**

* Sandbox: on macOS, wildcard read-deny rules (e.g. `**/.env`) now take precedence inside allowed read regions, cover matched directories' contents, and can't be bypassed by renaming the denied file
* Changed the `/model` picker to highlight only the newest model's name, so the highlight marks the new release rather than an arbitrary subset of the list
* `/goal`: an idle session whose goal is parked behind long-running background work now checks in automatically after 30 minutes (then 1h, 2h) instead of waiting for you to return
* `/usage` now shows the usage-credits spend row for Team and Enterprise members, and shows a capped row at 0% before anything is spent
* SIGTERM in print/SDK mode no longer records an interrupted turn or synthetic tool denials before exiting; running commands are still terminated and the process still exits with code 143
* Pressing Enter on a slash-command typo or a command unavailable in this session now reports it instead of running the closest fuzzy match; prefixes and aliases still run
* Remote Control now marks a session offline within seconds when the CLI exits or its terminal closes
* `SendMessage` now refuses further messages to a session up front once a rapid burst would exceed what that session's inbox accepts, instead of reporting them sent while they were dropped
* Aligned the session title chip on the prompt border with the footer's right edge
* Right-aligned footer items (goal indicator, session state, background agent status) and truncated notices now share a consistent right margin with the rest of the prompt area

**Improved**

* Improved startup performance: the session counter is now written in the background
* Improved auto mode: `Monitor` allow rules are now set aside while auto mode is active, so Monitor commands are reviewed the same way Bash commands are
* Improved auto mode on Bedrock, Vertex AI, and Foundry, and when telemetry is disabled: the classifier now uses the same defaults as on the Claude API, including severity-scored classification
* Improved auto mode: the git status check can no longer be fooled by a repo's `status.showUntrackedFiles=no` setting into reporting a clean tree

**16 bug fixes**

* Fixed clipboard copy, background housekeeping, background sessions, and local MCP logs breaking after the directory a session had switched into was removed (since 2.1.229)
* Fixed the fullscreen renderer failing permanently after a single failed start: it now falls back to the classic renderer instead of exiting on every subsequent launch
* Fixed the `/model` picker rendering taller than the terminal: it now shows only as many models as fit the window, with the rest reachable by scrolling
* Fixed `SendMessage` calls being rejected when a malformed closing tag left the message text inside the summary field
* Fixed unhandled promise rejections when a subprocess fails to start, for example `powershell.exe` on WSL with Windows interop disabled (regression in 2.1.234)
* Fixed fullscreen mode sometimes not showing a newly sent message until the next update after the terminal was resized
* Fixed a blank band that could remain above the prompt after clearing a multi-line prompt, and panes not repainting after resizing the terminal away and back, in fullscreen mode
* Fixed the managed-settings approval prompt sometimes not appearing at startup while still capturing the first keypress as approval
* Fixed terminal tab titles jumping in tmux (iTerm tmux integration): the title is now written only when its text changes instead of animating every 960ms
* Fixed an unclear error when the cloud environments list came back empty or malformed
* Fixed the Fable 5 first-time usage-credits prompt auto-selecting the fallback model after 60 seconds with no answer when using Remote Control
* Fixed spinner tips never appearing, with a repeated background error, when the cached guest-pass reward in `~/.claude.json` was malformed
* Fixed skills hot-reload in SDK/VS Code sessions raising an error on every skills change after the session's working directory was deleted (2.1.229+)
* Fixed self-hosted runner sessions released on idle, retire, or startup timeout occasionally resuming on another runner before the post-session hook had finished
* Fixed the Clawd mascot's eyes and feet rendering unevenly in iTerm2 at some font sizes
* Fixed occasional runaway session recaps: recap text (automatic and `/recap`) is now capped at 400 characters, cut at a word boundary

**2.1.235**

August 18, 2026

**Added**

* Added an optional `spellcheck` setting that underlines misspelled words in the prompt input as you type, using your installed `aspell`, `hunspell`, or `ispell`

**Changed**

* Vim mode: NORMAL mode and cursor position are now preserved when toggling the detailed transcript (ctrl+o) or closing a panel
* Dialogs: arrow keys and Enter pressed in quick succession now select the option you navigated to instead of the previously highlighted one
* `SendMessage` now refuses messages too large for cross-session delivery up front instead of silently dropping them
* Remote Control: `claude rc` now applies the same enterprise-gateway availability check as interactive startup

**Improved**

* Improved memory and CPU usage while cloud sessions such as `/ultrareview` or `/autofix-pr` run in the background — their event streams are no longer re-scanned and re-rendered on every update
* Improved permission dialogs: display text and "don't ask again" options now always match what a grant would cover, and "don't ask again" is withheld when contents cannot be fully displayed
* Improved the embedded `grep` in native macOS/Linux builds: pathological patterns now fail fast instead of exhausting memory, and `-m N` with `-A/-C` prints correct context
* Improved the context-limit error to say when auto-compact is off and point to `/config` to re-enable it

**10 bug fixes**

* Fixed whole-prompt-cache invalidation when a language server disconnected or reconnected mid-session
* Fixed nested markdown list items misaligning at depth 3+ and added a hanging indent to wrapped list items in the terminal UI
* Fixed prompt input highlights (slash commands, keywords, mentions) appearing shifted by one or more characters in some multi-line prompts
* Fixed Shift+Tab inside the permission prompt's comment field approving the edit and granting session-wide edit permission instead of closing the field
* Fixed the Agent tool advertising a general-purpose default in sessions where that agent is unavailable: an omitted `subagent_type` there now gets a clear error listing the available agents
* Fixed notebook cell delete/replace approval dialogs silently omitting the existing cell content when the notebook or cell could not be read; the dialog now says why
* Fixed slash commands run while Claude is responding showing HTML entities instead of the actual characters
* Fixed the prompt footer not showing the "Update installed" restart notice after a background auto-update
* Fixed the expanded task list (`ctrl+t`) always starting collapsed when resuming or relaunching into a session that still has open tasks
* \[VSCode] Fixed focus jumping between open Claude tabs on its own when a window with several Claude panels is restored or reloaded

**2.1.234**

August 17, 2026

**Added**

* Added the optional `CLAUDE_CODE_PROJECT_DIR_NAME` environment variable: hosts that give each session its own config directory can choose a short name for the per-project transcript directory
* Added the `selection:clear` keybinding action, so a key can be bound to clear an in-app text selection; also works in the agents view
* Added a GitLab merge request badge to the footer and statusline: repos with a GitLab remote and an authenticated glab CLI show MR !N with draft/pending/green states

**Changed**

* Claude Code now continues your session automatically when a claude.ai usage limit resets; turn it off in `/config` ("Continue automatically at usage limit")
* Claude is now told to use your account email only to identify you, and not to send it to unrelated services unless you ask
* Security: remote file reads, session restore, CLAUDE.md includes, workflow scripts and file uploads now reject Windows NT-namespace (`\??\`) paths, hardening the remaining pre-approval file accesses against the NTLM credential-leak vector
* Remote Control: signing this computer in to a different claude.ai account or organization now stops the running session within seconds and says why, instead of a misleading HTTP 404 hours later
* Remote Control sessions started from Claude Code Desktop or VS Code now keep phones and claude.ai/code updated on the session's permission mode (and claude.ai/code on the model) as they change
* Remote Control: effort picks made on a phone or on claude.ai/code now apply to terminal- and Desktop/VS Code-hosted sessions, and the session publishes its effort level to connected clients
* `SendMessage` and `ListAgents` now say when your account's session list was too long to check completely, instead of treating unseen sessions as absent
* Expired Anthropic profile credential now points you at `/login` when a claude.ai login would take precedence
* Reduced the context cost of loading the built-in `claude-api` skill from \~200k+ tokens to \~25k by loading reference docs on demand
* `/permissions` can now be opened while Claude is working — rule changes apply to the rest of the current turn
* `/add-dir <path>` can now be used while Claude is working; `/add-dir`, `/autocompact`, `/theme`, `/help`, `/config` and `/advisor` dialogs open mid-turn in the fullscreen TUI
* `/goal` now clears itself with a notice when a turn dies on an unrecoverable error (e.g. revoked auth, an exhausted credit balance, or a context overflow) instead of staying armed
* `/goal`: when background tasks keep a goal waiting for 30+ minutes, Claude now checks in on them instead of waiting indefinitely (set `CLAUDE_CODE_GOAL_CHECKIN_MINUTES=0` to opt out)
* `claude setup-token` now rejects unexpected extra arguments instead of silently ignoring them
* Changed Esc in fullscreen mode to no longer clear a mouse text selection: it interrupts or dismisses as usual and the selection stays highlighted
* Removed the redundant "Allowed by auto mode classifier" line that auto mode showed under every Agent tool call
* Removed the "Default teammate model" setting from `/config`; agent-team teammates now use the leader's model unless the spawn names one
* Dimmed the elapsed-time counter on the running tool header so it no longer competes with the bold counts
* Background task notifications delivered between turns are now sent to the model inside `<system-reminder>` tags, matching mid-turn delivery
* Mantle: skip the admin-pin availability probe at startup when a main-loop model is already picked
* Windows: startup no longer stalls on repeated rename retries when `~/.claude.json` is read-only

**Improved**

* Improved the transcript: your own prompts now render markdown (highlighted code blocks, inline code, lists) the same way replies do
* Improved the "API returned an empty or malformed response" error to say what came back (content type, body kind, size, request ID) and why the original streaming request failed
* Improved auto-generated session titles to read as short, specific names (e.g. "Login button bug") rather than sentences restating your request (e.g. "Fix the login button on mobile")

**24 bug fixes**

* Fixed auto mode in very long sessions repeatedly re-checking and denying sandboxed commands' network access after the conversation had been compacted
* Fixed session-scoped permission answers (including denies) being dropped when answering background subagent tool permission prompts
* Fixed a crash when an API response on the non-streaming fallback path (typically via third-party gateways) contained a thinking block missing its thinking field or a text block missing its text field
* Fixed markdown rendering becoming extremely slow for some messages containing unusual Unicode sequences
* Fixed `SendMessage` rejecting a recipient copied from `ListAgents` when the session name is at the 200-character cap or emoji-heavy
* Fixed repository detection mis-reading the host of git remotes with unusual userinfo, producing links and repo-specific behavior for the wrong host
* Fixed MCP diagnostics printing resolved secrets: scope-conflict warnings now show the configured `${VAR}` form, and connection-failure details show only the server origin
* Fixed `strictKnownMarketplaces` allowlists accepting SCP-style git marketplace sources whose host differs from the one git would actually connect to
* Fixed modal text such as the `/login` OAuth URL losing characters when copied in fullscreen
* Fixed a `---` horizontal rule in rendered markdown running into the line after it
* Fixed consecutive shell commands splitting into multiple "Ran 1 shell command" rows when todo/task updates were interleaved between them
* Fixed dialogs like `/permissions` opened while a `!` shell command was running being dismissed when the command finished
* Fixed a queued `!` shell command being sent to the model as plain text after pressing up-arrow to edit the queued input
* Fixed queued messages reappearing in the prompt history while still queued, Esc while selecting a queued message no longer interrupts the turn, and `!` mode no longer sticks after a mid-turn submit
* Fixed accepting the "Try the new fullscreen renderer?" prompt restarting the session without its permission mode (e.g. `--dangerously-skip-permissions`), tool allow/deny rules, model or effort flags
* Fixed `/tui` dropping launch `--allowed-tools`/`--disallowed-tools` rules when it restarts; it now declines to switch, with the reason, when the session has restrictions a restart can't carry over
* Fixed trust prompts omitting the repository-wide scope warning when the directory was first seen before the repository existed there
* Fixed a case where an IDE diff tab closing during a permission re-prompt could answer the new prompt with the previous input
* Fixed: files sent to the user during Remote Control sessions hosted by Claude Code Desktop or VS Code now upload, so they open on phone and web instead of showing an empty card
* Fixed: after `/login` while `CLAUDE_CODE_OAUTH_TOKEN` is set, the stale-token reminder no longer leaks into Claude's automatically resumed turn — it now appears only to you
* Fixed: permission previews now relay only to channel servers admitted by the inbound trust gate, and a server's explicit permission-capability opt-out is honored
* Fixed: credential masking on relayed permission previews can no longer hide commands, paths, or destinations from the approver; oversized private-key blocks now redact under full-strength redaction
* Fixed: provider API tokens that mask on permission previews now mask even when directly followed by shell delimiters
* Fixed Claude Desktop inter-session messages being silently dropped by the recipient session when cross-session messaging read as disabled, which left the sender's query "thinking" for many minutes

**2.1.233**

August 14, 2026

**Added**

* Added GitLab merge request URL support to the `--worktree` flag and the `claude agents` view (where MRs display as `!N`)
* Added an opt-in `forward_user_identity` apps gateway setting on Anthropic upstreams that sends the signed-in user's identity as headers, so a proxy behind the gateway can attribute spend per user
* Added opt-in memory cgroup support for Bash tool commands on Linux (`CLAUDE_CODE_TOOL_MEMORY_LIMIT`) so a runaway build can't stall the session
* Added `CLAUDE_CODE_WEBFETCH_CACHE_TTL_MS` environment variable to configure the WebFetch session URL cache TTL (default unchanged: 15 minutes)

**Changed**

* Changed the GitHub app setup tip to no longer appear in repositories whose origin remote is on gitlab.com or bitbucket.org; the enterprise marketplace tip now covers non-GitHub internal git hosts
* Todo/task-tracking tools (TaskCreate/Get/Update/List, TodoWrite) are no longer available on Opus 4.8, Sonnet 5, Fable 5, Mythos 5, and newer models; set `CLAUDE_CODE_ENABLE_TODO_TOOLS=1` to bring them back
* Reverted the 2.1.232 Bash permission changes for Cygwin-style symlinks on Windows and for input redirections (`< file`); a narrower version will return in a later release

**5 improvements**

* Improved `claude self-hosted-runner` session start time: the session branch is now created without rewriting the working tree, and two server round trips no longer block the agent's launch
* Improved apps gateway error forwarding: 400/413 errors from Vertex, Foundry, and Claude Platform on AWS upstreams now carry the upstream's own message; fixes a bug with auto-compact on apps gateway
* Improved `claude plugin validate` to check a bare `.claude/skills` directory, reporting SKILL.md files whose frontmatter fails to parse
* Improved screen reader mode: the `/effort` selector renders as a numbered list with a typed-number prompt, and hint and dialog text is no longer clipped
* Improved print mode diagnostics: a `[claude-code:unrecognized_model]` line is written to stderr when a request goes out for a model ID Claude Code doesn't recognize; map it with `modelOverrides` to silence

**8 bug fixes**

* Fixed cloud sessions occasionally being marked as lost when the environment shut down while Claude was waiting on a permission prompt
* Fixed MCP v2 connections endlessly reopening the subscriptions/listen stream against servers that terminate long-held streams on a fixed timeout (e.g. serverless hosts)
* Fixed Notification hooks not firing for permission prompts when running under Claude Desktop or VS Code
* Fixed idle sessions on Linux sometimes keeping one CPU core at 100% when sandboxing is enabled
* Fixed bundled skill aliases like `/checkup` and `/review` reporting "Unknown command" in `-p` mode or with plugins/MCP loaded when a user or project skill shadows the bundled skill
* Fixed skill/command argument substitution to prevent argument values from being re-expanded as template markers
* Fixed Windows paths spelled with the NT `\??\` device prefix bypassing UNC path validation, closing an NTLM credential-leak vector
* Windows: fixed auto mode repeatedly stopping for manual approval on ordinary `cd <dir> && <command> > file` Bash commands (a 2.1.232 regression)

**2.1.232**

August 13, 2026

**Added**

* Added `/config` rows for "Dialog expiry" and "Messages from your other sessions" (cross-session inbound accept/hold/refuse)
* Added secret redaction for GitLab token families (`glrt-`, `gloas-`, `glptt-`, `glagent-`, `glimt-`, `glsoat-`, `glcbt-`, `glft-`, `glffct-`) and full redaction of routable `glpat-`/`gldt-` tokens; the `glab` CLI config store gets the same sandbox and credential-path protection as `gh`
* Added GitLab support to plugin marketplaces: bare `gitlab.com` repo URLs (including nested subgroups) now clone like `github.com` URLs, and clone auth-failure hints name your actual git host

**Changed**

* Subagent forking is now on by default: a `subagent_type: "fork"` subagent inherits the full conversation and prompt cache, and non-teammate agent spawns in interactive sessions now run in the background by default
* Type `@` in the prompt to mention another Claude session by name; Claude then uses `SendMessage` to reach that session directly
* `SendMessage` now delivers to a bare name that exactly matches one live session, instead of asking to confirm with a ref first
* Interactive sessions on one machine now keep unique names: starting or renaming a session to a name another live session already uses gives it a `name-word-word` variant and tells you
* Settings: `additionalMarketplaces` and `allowedMarketplaces` are now accepted as friendlier aliases for `extraKnownMarketplaces` and `strictKnownMarketplaces`
* Enterprise policy: a url-typed `blockedMarketplaces` entry for a bare repo URL keeps blocking that URL when the CLI classifies it as a git clone
* Gateway: the `desktop:` overlay now accepts every released Desktop setting (was 11 hand-listed keys), validated at boot against Desktop's own schema; unknown or invalid keys fail boot
* Gateway: empty `managed.policies[].match.groups`/`admin.admin_groups` entries and malformed `email_domain` values (empty, or containing `@`, whitespace, or commas) now fail at boot instead of silently matching no one or granting admin access
* Fable 5 is offered as an advisor in `/advisor` again for organizations with Fable access, with usage-credits consent set up through `/model fable`
* Remote Control: resuming a conversation whose session was deleted from claude.ai or the app now starts a replacement instead of failing with a message about your login (regressed in v2.1.227)
* `/feedback` and `/bug` now open immediately when invoked while Claude is responding, instead of waiting for the turn to finish
* `/plugin install plugin@marketplace` now refreshes the marketplace first, so newly published plugins install without a manual marketplace update
* `/code-review` at high, xhigh, and max effort now runs in a background agent like the other levels
* Pasted and clipboard images are read without blocking the event loop
* Remote Control now keeps reconnecting for about 30 minutes after a network blip and no longer drops after a few blips spread across an hour
* Remote Control: resuming a conversation no longer silently takes Remote Control away from another Claude Code on the same machine that still has it; run `/remote-control` there to move it
* Updated agent panel: completed subagents hide immediately with a `/tasks` footer hint, and the "↓ N more" overflow indicator moved left for visibility
* Remote Control: the terminal now says whether a session was taken over by another device, ended from another app, or deleted, and stops suggesting a reconnect that would undo it
* Bash input redirections (`< file`) are now permission-checked like their argument spellings on all platforms
* Shortened the message shown when resuming a completed background agent
* Cowork sessions no longer inline external @-imports from user-scope memory files
* Hardened the auto-generated cross-session messaging socket directory on shared `/tmp`: a pre-planted symlink or another user's directory is now refused instead of used
* Hardened the Linux filesystem sandbox against a protected-path bypass
* Changed `sandbox.ripgrep` to be honored only from user, managed, and `--settings` settings; project settings can no longer override the sandbox's ripgrep binary
* Removed the startup tip suggesting you create custom subagents, and the matching nudge in the `/powerup` tour

**Improved**

* Improved fullscreen streaming: long sessions stay responsive because the whole conversation is no longer re-normalized on every update
* Improved the managed settings approval dialog: shows endpoint URLs, uses clearer wording for telemetry-only changes, skips routine OpenTelemetry options, and requires approval for server-managed sandbox binary overrides (`sandbox.bwrapPath`, `sandbox.socatPath`, `sandbox.ripgrep`)

**19 bug fixes**

* Fixed a PowerShell permission bypass where variable-writing parameters could silently overwrite `$PSDefaultParameterValues` and redirect later commands' file access
* Fixed a Windows permission bypass where Git Bash followed Cygwin-style symlinks that path validation saw as regular files; writes through them now require permission approval
* Fixed nested git repositories inheriting trust from a parent directory; each repository now requires its own trust confirmation
* Fixed MCP connections hanging for the full 30-second connect timeout when a server fails to answer or sends a malformed reply to the protocol-version probe
* Fixed Remote Control sessions hosted by a bridge inside a cloud session inheriting that session's transcript or credentials
* Fixed Remote Control sessions started from Claude Desktop or an IDE appearing as a new claude.ai session each time the local session was resumed; they now reattach to the existing one
* Fixed Remote Control sessions appearing unreachable to newly attached clients while idle
* Fixed Remote Control bridge sessions not restoring conversation history when the session worker restarts
* Fixed Cloud gateway `/login` exiting silently or leaving an unresponsive terminal after "Press Enter to continue" when managed settings failed to load; the reason is now shown
* Fixed voice mode on native builds getting stuck on "listening…" when the voice service rejected the connection; the rejection is now shown immediately
* Fixed mTLS client certificate rotation requiring a restart; Claude Code now reloads the rotated cert and key automatically on connection errors
* Fixed malformed AWS or Vertex region values being used to build request URLs; they now fall back to the default region
* Fixed stream idle timeout errors failing the request instead of recovering on Bedrock, Vertex, and gateway deployments
* Fixed content-sized overlays containing truncated text rendering one column too wide, and start-truncated text collapsing to an ellipsis
* Fixed a stray garbled character where a long shell-command or agent-description preview was cut off mid-emoji
* Fixed a startup race that could silently unregister a plugin marketplace due to concurrent writes to `known_marketplaces.json`
* Fixed `/update` and `/tui` refusing to restart while work that survives the relaunch was running
* Fixed usage-limit guidance suggesting unavailable slash commands in SDK and remote sessions
* Fixed the consent message for interactive `--advisor fable` launches, which told you to run `/model fable` in an interactive session that had just exited

**2.1.231**

August 13, 2026

* Fixed MCP OAuth sign-in failing with a redirect URI mismatch for servers that use a pre-registered OAuth client, such as Slack

**2.1.229**

August 12, 2026

**Added**

* Added server-supplied Claude Code hook support for self-hosted runner sessions, matching managed-environment behavior
* Added SSE keepalive pings to gateway streaming responses during long thinking pauses, preventing idle-timeout disconnects on Vertex and Bedrock upstreams
* Added plugin marketplace `command` sources: a local command (e.g. an IDE) prints the plugin directory, which is re-resolved each session and applied without a restart; `mode: "link"` uses it in place
* \[VSCode] Added session groups in the sidebar — right-click to create, rename, or delete; Cmd/Ctrl- or Shift-click to move several sessions at once

**Changed**

* Documented `claude remote-control --continue` for resuming the most recent Remote Control session
* `ListAgents` now marks disconnected Remote Control sessions as `offline` and labels your cloud sessions as `cloud`
* Updated `/login` to repeat the `CLAUDE_CODE_OAUTH_TOKEN` override warning after a successful login
* Changed `/commit-push-pr` so git/gh commands with dangerous flags (`--force`, `--amend`, `--no-verify`, etc.) are no longer auto-approved
* Changed self-hosted runner Windows startup to require an explicit `--base-dir`; there is no default checkout directory on Windows
* \[VSCode] "Report a problem" and `/bug` now open the built-in feedback dialog instead of a retired survey link
* \[VSCode] Made the `/btw` side-question panel resizable by dragging its boundary, in both side-docked and stacked layouts

**Improved**

* Improved workflow fan-outs to stagger same-prefix sibling agents so subsequent agents read the cached prompt prefix instead of re-paying it (`CLAUDE_CODE_WORKFLOW_PREFIX_STAGGER_MS=0` disables)
* Improved "prompt is too long" errors to explain why automatic compaction could not recover instead of only suggesting `/compact`
* Improved sandbox: IPv6 literals in network domain lists are now bracketed (`[::1]:443`), and ambiguous spellings are enforced fail-closed and flagged by `/doctor`

**18 bug fixes**

* Fixed long responses partly disappearing while streaming and being printed twice in the terminal
* Fixed a crash to the error screen (including on `--resume` of the affected session) when a tool call had a non-string `glob`, `file_path`, or `command` value
* Fixed a RangeError crash when a progress bar or markdown table rendered in a very narrow terminal window (could also crash `claude --continue`/`--resume` at startup)
* Fixed a crash on Windows when a tool call or message referenced a file by an extended-length (`\\?\`) or UNC path
* Fixed auto mode failing on every tool call for users who disable the attribution header via `CLAUDE_CODE_ATTRIBUTION_HEADER` (direct Anthropic API connections)
* Fixed `/model` rejecting Sonnet/Opus 1M for claude.ai subscribers using a custom `ANTHROPIC_BASE_URL` gateway
* Fixed MCP OAuth with strict authorization servers by using `127.0.0.1` instead of `localhost` in the redirect URI
* Fixed Remote Control clients showing a stuck working spinner after a slash command typed in the laptop terminal
* Fixed the Claude Code Review workflow generated by `/install-github-app` completing without posting its review on the pull request
* Fixed multi-second UI stalls after editing a file with thousands of IDE diagnostics while the IDE extension is connected
* Fixed one-shot `claude plugin` commands leaving a stray liveness file that could prevent cleanup of outdated plugin versions
* Fixed dynamic workflows inside CPU-limited containers using the host machine's core count instead of the container's CPU limit
* Fixed a file-watcher handle leak after atomic file replacements, and an uncaught error on Windows when the scheduled-tasks watcher failed on a network or virtual filesystem
* Fixed SDK and `--input-format stream-json` sessions getting a 400 API error when a whitespace-only message was submitted
* Fixed conversations whose messages alone exceed the API's 32 MB request limit retrying compaction when no images or documents can be stripped; they now fail once with a clear message
* Fixed OpenTelemetry export from Claude Desktop sessions being rejected by the Desktop-managed gateway when that gateway is also the telemetry endpoint
* Fixed self-hosted runner and other remote sessions exiting at startup when `managed-mcp.json` is deployed and the server delivers MCP servers; those servers are now skipped with a warning
* Fixed self-hosted runner repository preparation hanging on a Git Credential Manager prompt; git now fails fast when credentials are missing

**2.1.228**

August 11, 2026

**Changed**

* Hardened skills synced from claude.ai: they no longer shadow local commands or MCP prompts, their descriptions are sanitized and labeled, and on your machine their bodies don't run `!` commands or expand `@` files
* Updated terminal title busy-spinner glyphs to reduce tab-bar jitter on some terminals
* Changed the Write tool so newer models can overwrite an existing file they haven't read this session, matching the Edit tool's rules; older models still require the read first
* Removed the outdated note about auto mode sessions costing slightly more from the first-use notice for Pro, Max, and Team plans

**Improved**

* Improved cross-session messages: the sender and body now display inline instead of a collapsed line, and messages to Remote Control sessions on other machines show your Remote Control session name as the sender
* Improved Vertex AI credential handling: expired or missing Google Cloud credentials now fail within seconds instead of retrying for minutes
* Improved compaction progress: the retry countdown and stall hint now appear during compaction instead of only a progress bar

**11 bug fixes**

* Fixed interactive sessions that could stop redrawing entirely, while the process kept running, after a rare internal layout error
* Fixed `git` / Git Bash not being found on Windows when Claude Code is launched from a parent folder of the git installation
* Fixed `/tui` reverting the session to an earlier model when `/model` had been changed since the last response
* Fixed cross-session messaging sometimes starting without an inbox in the first session after install or upgrade
* Fixed Remote Control `/resume` while connected leaking the resumed conversation's title or history into the connected session
* Fixed `claude self-hosted-runner` sessions failing on every fresh runner when the `checkout` hook fails for a repository the session doesn't push to; that repository is now skipped with a warning
* Fixed self-hosted runners ending sessions in the gap between a background task finishing and the follow-up turn starting
* Fixed session cleanup deleting contents inside a project's memory folder
* Fixed background plugin-cache cleanup deleting a plugin's cache when its only version is a symlinked development checkout
* Fixed a settings-merge issue where a marketplace entry redefined in a higher-precedence settings tier could inherit another tier's custom headers; marketplace entries now merge as whole entries
* Fixed the deferred-tools reminder occasionally being sent to the model twice after a skill invocation

**2.1.227**

August 10, 2026

* Fixed feature flags being evaluated without the user's subscription tier when a session started with an expired login token, which could wrongly prompt Max plan users to enable usage credits for Fable
* Fixed every Bash command failing under `claude-code-action` with `allowed_non_write_users` on GitHub-hosted runners
* Fixed `/tui` bringing back a conversation that had been rewound to before its first message
* Improved slash-command menu: blue now marks only the selected row, matched characters are bolded instead of recolored, and emoji or accented names keep their glyphs
* Improved performance: fewer event-loop stalls on file-not-found suggestions and at-mention size checks

**2.1.226**

August 8, 2026

* Bug fixes and reliability improvements

**2.1.225**

August 8, 2026

**Added**

* Added gateway spend-limit support to Claude Code's usage warning; the limit-reached message now names the cap, its reset time, and the operator's message (requires the gateway on 2.1.225)
* Added a workspace trust prompt to `claude agents` for untrusted directories, matching the behavior of `claude`

**Changed**

* SendMessage can now start a conversation with your Remote Control sessions on other machines by name (`ListAgents` shows them as `name [ref]`), instead of only replying after they message you first
* SendMessage: a Remote Control recipient you already confirmed is never swapped for a same-named session on this machine when its own list couldn't be checked

**Improved**

* Improved Remote Control: photos attached from the Claude app are now shown to Claude directly instead of being read from disk with a separate tool call

**9 bug fixes**

* Fixed a transient 401 replacing a long-lived `CLAUDE_CODE_OAUTH_TOKEN` with a stored login's short-lived token, breaking headless sessions until restart
* Fixed MCP OAuth servers on macOS intermittently failing with a burst of 401 errors, as if never authenticated, after a keychain read timed out
* Fixed auto mode counting a safety-filter refusal of its own permission check toward the consecutive-block limit; the action is still denied, but the model is now told to move on rather than retry
* Fixed cross-session messages staying parked without a notice or expiry in headless sessions and during startup
* Fixed conversation history breaking on Remote Control session resume after very large conversations were compacted
* Fixed hovering over a session in another project in the agents list changing the directory the next agent starts in
* Fixed `claude self-hosted-runner` registering and then failing every session when `--base-dir` cannot be created or written; it now exits at startup with a clear error
* Fixed Claude Code on the web sessions being misreported as stuck, re-sending a growing event backlog on every reconnect
* \[VSCode] Fixed Focus view folding away the latest to-do list, a pending question's context, and settled answers; thinking-only folds show "Thought for Ns" and re-collapse when their turn completes

**2.1.224**

August 7, 2026

**Added**

* Added self-hosted environments: `claude self-hosted-runner` turns your own machines or containers into a place Claude Code web, mobile, and desktop sessions can run, on Team and Enterprise plans
* Added `archive` plugin source: install plugins from a zip over HTTPS without git or npm, with optional SHA-256 pinning
* Added a cancel-and-confirm step when removing an unavailable paste changes a command's text
* Added `ANTHROPIC_BEDROCK_REGION_PREFIX` env var for Bedrock to prefer a specific cross-region inference profile over the `AWS_REGION`-derived one
* Added `crossSessionInbound` and `dialogExpiry` settings: cross-session messages sent to a session running with bypassed permissions are held for your approval, and messages to other sessions auto-deliver
* Added sandbox credential-masking options: `extract` and `onExtractNoMatch` for structured env values, `decode: "jwt"` with `maskClaims` for JWT-aware masking, and `awsPairs`/`sigv4` for AWS SigV4 re-signing; these need `network.tlsTerminate` and are honored only from user, managed, or `--settings` settings
* Added cross-session `SendMessage`: Claude Code sessions can now message each other, on any of your machines, with `ListAgents` to discover them (macOS and Linux)

**Changed**

* Removed the 200-subagent-per-session spawn cap; long-running sessions no longer refuse new agents (concurrency and depth limits still apply)
* Changed managed settings: the approval prompt no longer re-appears after re-login or org switching when the organization's settings are unchanged
* Changed the feedback-survey transcript share: with your consent it now also uploads the last request's model settings — the system prompt (which includes your `CLAUDE.md` instructions), tool definitions, and model parameters. Secrets are redacted as before, and these fields are dropped first if the share is too large
* Changed the Bash tool description to always note that command output is displayed to the model, not reliably to the user
* Changed recalled paste placeholder numbers to renumber when accepted into the input
* Changed Remote Control to archive the stale server session instead of leaving a dead one listed when a fresh session is minted after compaction or `/resume`

**Improved**

* Improved fullscreen mode to keep the full pre-compaction history in scrollback across repeated compactions, instead of only the most recent interval
* Improved Remote Control: attached web and mobile clients now see compaction progress and the post-compaction boundary instead of a silent pause; `/clear` resets now propagate to attached clients
* Improved Remote Control: connection failures now show a persistent failure indicator with details and a reconnect shortcut, instead of only an 8-second toast

**15 bug fixes**

* Fixed long (>200 char) project paths resolving to another project's session directory under a shared sanitized prefix; session list, rename, fork, delete and `/resume` no longer cross projects
* Fixed `SendMessage` reporting "Message sent" when the write to a teammate's inbox had actually failed; failed deliveries are now reported as errors
* Fixed sandbox filesystem deny entries written with a trailing slash (e.g. `denyRead: "~/.aws/"`) being silently bypassable on Linux and macOS
* Fixed sandbox violation details never appearing in Bash tool results; Claude now sees which file or network access was denied and why
* Fixed MCP tools that connect mid-turn being deferred for tool search without their names announced to the model
* Fixed plugin install records being silently corrupted when the same plugin is installed in multiple projects
* Fixed recalled or restored paste content occasionally attaching wrong data or silently losing text when the paste had aged out or placeholder numbers collided
* Fixed copy-on-select on Wayland sometimes not reaching the clipboard; the two selection writes no longer race
* Fixed the feedback survey's transcript share silently failing on long sessions; a failed share now shows an error instead of a success message
* Fixed Remote Control auto-start intermittently failing with "Remote credentials fetch failed" on a cold start with a stale login token
* Fixed Remote Control and SDK clients showing a blank "(no content)" message after `/clear` and other output-less commands
* Fixed a Remote Control session recreated after its server session expired uploading prior local conversation history into the new session
* \[VSCode] Fixed the extension showing Remote Control as connected after the connection failed
* Fixed a session resume silently reconnecting Remote Control after the user turned it off (`--resume`, SDK hosts, and the VS Code extension)
* \[VSCode] Fixed sessions not honoring `remoteControlAtStartup` when explicitly enabled

**2.1.223**

August 6, 2026

**Added**

* Added owner wildcard entries (`"owner/*"`) to the `strictKnownMarketplaces` and `blockedMarketplaces` managed settings for allowing or blocking all marketplace repos under a GitHub org
* Added a warning when workflow agents, forked skills, slash commands, or resumed background agents' requested subagent model is restricted and the parent model runs instead
* Added a `/teleport` hint in cloud sessions showing how to continue locally with `claude --teleport <session id>`

**Changed**

* Changed `CLAUDE_CODE_DISABLE_1M_CONTEXT` to hold every Claude model with a native 1M window to 200K via auto-compaction, not just a fixed list; a startup warning now appears when auto-compaction isn't holding the session to 200K
* Changed auto-compact to keep sessions on unrecognized model IDs within the assumed context window instead of letting them grow past it; set `CLAUDE_CODE_DISABLE_UNKNOWN_MODEL_WINDOW_ENFORCEMENT=1` to restore the previous behavior
* Changed `/review` to be an alias of `/code-review`, which reviews the current diff or a PR (`/code-review <level> <pr#>`); use `/code-review ultra` for a deep cloud review
* Changed `/code-review` with no effort level to reuse the level you typed last; type a level like `/code-review high` to change it

**12 bug fixes**

* Fixed a Bash permission bypass where a crafted command could hide parts of itself from permission checks
* Fixed permission prompts so commands padded with tabs or invisible Unicode can no longer hide part of the command from the approval dialog
* Fixed workflow scripts being able to use dynamic `import()` to run code outside the workflow sandbox
* Fixed a permission gap where an agent definition's `bypassPermissions` mode ignored the org bypass-permissions disable policy
* Fixed resuming a session after a mid-session `/cd` coming back empty
* Fixed gateway model discovery hiding Claude models registered under provider-prefixed IDs such as `vertex_ai/claude-*` or `bedrock/anthropic.claude-*`
* Fixed `modelOverrides` keys that aren't Anthropic model IDs being treated as the session's canonical model ID; unknown keys are now ignored as documented
* Fixed managed settings: server-delivered settings no longer disable the env block of a machine-local `managed-settings.json` or MDM profile; admin env now merges per key
* Fixed sandboxed commands failing to start on Linux when `sandbox.filesystem.denyWrite` covers the working directory
* Fixed forked background agents getting stuck "already resuming" for the rest of the session when rebuilding the fork's parent prompt failed during resume
* Fixed a resumed session failing every turn, or leaving the interactive app on an unresponsive error screen, when its history held a malformed diagnostics attachment
* Fixed a rare hang when parsing unusual `git push` output

**2.1.222**

August 4, 2026

**Changed**

* Changed Remote Control auto-start so repo-local settings (`.claude/settings.json` or `.claude/settings.local.json`) can no longer turn it on (they can still turn it off); enable it at user scope via `/config`
* Removed ultraplan feature

**Improved**

* Improved auto mode safety: messages sent to other agent sessions via `SendMessage` are now evaluated by the permission classifier before dispatch
* Improved the refusal when Claude tries to invoke a skill with `disable-model-invocation`: Claude is now told to ask you to run the skill instead of replicating its workflow
* Improved the `/diff` view, the Remote Control workspace diff, and file-edit diffs in Claude Code on the web sessions to use raw git blob content, ignoring workspace-configured diff drivers and textconv

**16 bug fixes**

* Fixed worktree-isolated sessions and their subagents being able to run destructive git commands against the main checkout; isolation now applies to file edits and Bash in every session type
* Fixed PreToolUse auto-allow hooks bypassing tool restrictions in background agent tasks (summaries, compaction, renames)
* Fixed `/usage-credits` on Team and Enterprise showing "you've already sent a usage credit request" for members whose earlier request was dismissed, blocking them from sending a new one
* Fixed the startup connectivity check hanging and then failing behind an HTTPS proxy; it now uses the same proxy-aware transport as API requests and times out with a clear message
* Fixed "Connection closed mid-response" errors being reported on responses that had actually completed
* Fixed `/usage` overattributing usage to MCP servers: a server's share now reflects only the requests that actually consumed its tool results, instead of every turn after any call to it
* Fixed sessions not linking to pull requests created after the branch was pushed, including through the GitHub REST API
* Fixed org-restricted `model: opus`-style subagent and teammate family aliases dropping to the parent model instead of stepping down to the newest org-allowed model in the family
* Fixed stream idle timeout firing on custom `ANTHROPIC_BASE_URL` gateways despite server keep-alive pings arriving on the wire
* Fixed claude.ai connectors being falsely marked as needing authorization when the session token is invalid — they now show a `/login` hint instead
* Fixed tool errors not being displayed for tools no longer available locally, for example after an MCP server is removed
* Fixed `SendMessage` rejecting a long summary — it now truncates instead, so sends no longer fail on a character limit
* Fixed the spinner's effort label in a subagent's transcript view showing the session's effort level instead of the subagent's own `effort:` setting
* Fixed rare crashes when a file watcher hit a filesystem error or during file-watcher teardown
* Fixed screen readers re-reading the whole input line on every backspace in `--ax-screen-reader` mode — end-of-line deletions now echo just the deleted characters
* Fixed host model-selection keys not taking precedence over a stale on-disk `managed-settings.json` when `CLAUDE_CODE_PROVIDER_MANAGED_BY_HOST` is set

**2.1.221**

August 4, 2026

**Added**

* \[VSCode] Added Focus view: a chat-menu toggle that hides tool activity behind an expandable per-turn summary with a live running-tool indicator, toggled with `Ctrl+Alt+F` or the "Claude Code: Toggle Focus view" command
* Added `mode: "mask"` for sandbox credential files on Linux and WSL — sandboxed commands read a sentinel copy (the whole file, or just the spans captured by an `extract` regex) while the sandbox proxy substitutes the real value on egress; on macOS file masking falls back to `deny`
* Added warnings to `claude plugin validate` when a marketplace or plugin name would be rejected by Claude Desktop's managed marketplace sync
* Added a `prompt-audit` subcommand to the `claude-api` skill for auditing prompts and tool descriptions for patterns written for older models

**Changed**

* Reduced prompt-cache costs for auto-mode permission checks by reusing the cached conversation prefix across decisions
* Changed background sessions to commit and push to preserve work, open a draft PR only when the task calls for one, follow your CLAUDE.md git instructions, and always end by reporting where the work lives
* Changed `/plugin install` to refresh a stale marketplace catalog and retry before reporting a plugin not found
* Changed plugins installed from `/plugin` to activate immediately when safe, instead of always requiring `/reload-plugins`
* Changed plugins to accept `"."` as a `skills` path, and the root-level `SKILL.md` validation error now suggests using the plugin root
* Changed `/status` to show the session kind: `interactive`, or a background job that is `attached` or `unattended`
* Changed emoji autocomplete to accept common alternate shortcodes like `:thumbsup:`, `:thumbsdown:`, and `:love:`
* Changed sessions forked with `/fork` to create a new worktree of their own instead of working in the original session's checkout
* Changed Claude in Chrome to close the browser tabs it opens once it no longer needs them
* Changed fast mode to report on the stream when usage credits run out mid-session, instead of failing silently
* Changed Monitor: a watch that exits without producing any output now says so instead of reporting "stream ended"
* Changed the Gateway `model` field validation: non-string values are rejected with a 400 instead of being forwarded
* Removed the repeated "Permission mode changed while the auto-mode classifier call was queued" notice from approval prompts

**5 improvements**

* Improved tool search on Google Vertex AI: re-enabled for Claude 4.5-generation and newer models
* Improved auto mode: permission checks for parallel tool calls are now cache-efficient, and switching modes while a check is pending reliably prompts instead of applying the stale result
* Improved Stats panel to count cache tokens in its token totals, with a breakdown by input, output, cache read, and cache write
* Improved `/ultrareview` error messages when a repo shares no history with its base: a checkout with no branches is now refused up front with advice to create one, and refusal hints no longer suggest `git fetch --unshallow` on clones that are already complete
* Improved Windows startup: process creation times are now read via a native kernel32 call instead of spawning PowerShell, so endpoint security tools that gate `powershell.exe` no longer prompt

**17 bug fixes**

* Fixed a Bash tool permission-check bypass where zsh could execute hidden commands in `[[ ]]` regex conditionals; affected commands now prompt for permission
* Fixed PowerShell permission checks mishandling paths containing quote characters on Windows; such paths now prompt for approval
* Fixed the thinking toggle having no effect for the rest of a session that started with thinking off; disabling an MCP server mid-connect no longer silently reverts
* Fixed MCP servers from `--mcp-config` not being connected before the first turn in print mode (`-p`), which made the model emit tool calls as literal text
* Fixed @-mentioned files being silently dropped when pressing Esc to retract a prompt and resubmitting it
* Fixed a crash when preparing API requests for SDK MCP tools named after built-in object properties such as `constructor`
* Fixed WebSearch failing with a 400 error at effort `xhigh`/`max` when thinking is disabled
* Fixed sandboxed large uploads failing with TLS errors through the sandbox proxy
* Fixed Team and Enterprise spend-limit message incorrectly blaming the org's monthly limit instead of your individual spend limit
* Fixed Bedrock authentication with AWS SSO named profiles failing in desktop-managed sessions on Windows machines that set a stray `HOME` environment variable
* Fixed `CLAUDE_CODE_RESUME_INTERRUPTED_TURN=0` not disabling interrupted-turn auto-resume; falsy values are now honored
* Fixed a rare wake-from-sleep race where two Claude Code processes could both refresh the same MCP connector or WIF OAuth token at once, forcing re-authentication
* Fixed renaming a session from Claude Code Desktop or claude.ai not updating the CLI's session name; session names from every rename surface are now sanitized
* Fixed plugin- and org-delivered skills named after terminal-only built-ins (e.g. `/help`, `/feedback`) being un-invocable in non-interactive sessions
* Fixed the "Plugins changed" notification lingering after plugins were reloaded instead of clearing
* Fixed Vim mode: the yank register now survives dialogs, history search, and the transcript view instead of being silently emptied
* Fixed Vim mode: undoing back to an empty prompt now arms the "press ← again" confirm before returning to the agent view

**2.1.220**

July 25, 2026

* Bug fixes and reliability improvements

**2.1.219**

July 24, 2026

**Added**

* Added Claude Opus 5 (`claude-opus-5`), now the default Opus model — 1M context, fast mode at $10/$50 per Mtok
* Added `sandbox.network.strictAllowlist` setting to deny non-allowlisted hosts for sandboxed commands without prompting
* Added `DirectoryAdded` hook that fires after `/add-dir` or the SDK `register_repo_root` control request registers a new working directory mid-session
* Added `mcp_server_errors` to the headless stream-json init event, listing `--mcp-config` entries skipped by config validation; terminal runs print a startup warning
* Added the `workflowSizeGuideline` settings key so the advisory Dynamic workflow size guideline can be set from any settings file; the `/config` row is hidden while one does
* Added nested subagent forwarding in stream-json: subagents spawned at depth-2+ now appear when `--forward-subagent-text` is set, keyed by their spawning Agent `tool_use` id
* Added HTTP status and error text to `claude mcp list` and `/mcp` when a server fails to connect, and a warning for MCP config values with hidden leading or trailing whitespace
* Added the current default workflow size to the running-workflow status line, with a pointer to `/config` for changing it

**Changed**

* Changed dynamic workflows to default to a medium size guideline (aim for fewer than 15 agents); pick another size or unrestricted with Dynamic workflow size in `/config`
* Changed managed MCP allowlist/denylist `${VAR}` entries to resolve from the startup environment and managed-settings env instead of settings-file env
* Changed the `/model` picker to highlight only the newest model's name, so the highlight marks the new release rather than an arbitrary subset of the list
* Removed Opus 4.7 from fast mode; `/fast` now applies to Opus 5 and Opus 4.8
* Updated the claude-api skill to default to Claude Opus 5, with a migration path from Opus 4.8
* Subagents can now spawn nested subagents up to depth 3 by default (was 1); set CLAUDE_CODE_MAX_SUBAGENT_SPAWN_DEPTH=1 to disable nesting

**Improved**

* Improved the "Remote Control is only available via api.anthropic.com" error to name the specific setting that caused it
* Improved `claude --teleport` to show which repo your current checkout points at when it doesn't match the session's repo

**8 bug fixes**

* Fixed `claude -p` text output dropping the answer already produced when a turn dies on a mid-stream API error
* Fixed the Fable model row showing "Requires usage credits" for plans that include it, when a stale cache had baked the label in
* Fixed the `/model` picker showing the merged Opus row as plain "Opus" instead of "Opus (1M context)"
* Fixed copy-on-select inside GNU screen printing base64 into the terminal instead of copying the selection
* Fixed Remote Control clients keeping a stale fast-mode status after a model switch, reconnect, or failed org check
* Fixed `CLAUDE_CODE_GIT_BASH_PATH` on Windows exiting or being used as bash when the path isn't a bash/sh binary; it's now ignored with a warning
* Fixed Vim mode: pressing ← on an empty prompt now returns to the agent view from NORMAL mode, not just INSERT
* Fixed screen-reader mode rewriting the entire input line on every keystroke instead of echoing only the typed character

**2.1.218**

July 22, 2026

**Added**

* Added screen-reader announcements of deleted text for word and line deletions (`Option+Delete`, `Ctrl+W`, `Cmd+Backspace`, `Ctrl+U`, `Ctrl+K`) in `--ax-screen-reader` mode
* Added an announcement when fast mode changes as a result of switching models via `/config model=<x>` or Remote Control
* Added `yes`/`no`/`on`/`off`/`1`/`0` (case-insensitive) as accepted values for skill and plugin frontmatter booleans, alongside `true`/`false`

**Changed**

* Changed `/code-review` to run as a background subagent, so review work no longer fills your conversation and keeps stacked slash commands as its review target
* Changed `/deep-research` to start only when invoked manually; Claude no longer launches it on its own
* Changed plan mode with auto to no longer prompt for Bash commands the static analyzer can't prove read-only; the auto-mode classifier judges them instead
* Changed server-managed settings so benign feature and cost toggles no longer trigger the settings-approval prompt
* Changed agent markdown files to reject agent names containing `:`, which is reserved for plugin namespacing
* Changed skills with `context: fork` to run in the background by default; opt out per skill with `background: false`

**Improved**

* Improved `/ultrareview` error feedback so Claude can correct an invalid argument instead of retrying it unchanged
* Improved auto mode: the dangerous-rm, background-`&`, and suspicious-Windows-path checks no longer open permission dialogs; the auto-mode classifier adjudicates them instead
* Improved sandbox command restrictions for IDE interactions
* Improved trust dialogs to name the repository root the grant covers

**23 bug fixes**

* Fixed Windows paths with `\u`-prefixed segments (like `C:\Users\unicorn`) being corrupted into CJK characters in tool inputs, which made those files inaccessible
* Fixed the left arrow key discarding the conversation with no undo: presses right after editing now ask to confirm, and Esc in the agent view returns to the conversation it backgrounded
* Fixed multi-line paste collapsing into one line with `j` in place of newlines in terminals that encode pasted newlines as Ctrl+J
* Fixed `/context` reporting stale pre-compact token usage after compacting from the message picker
* Fixed `/ultrareview` failing on descriptive arguments like "review my auth changes" — they now run a review of your current branch with the text applied as a note to the findings
* Fixed `/code-review ultra` silently running a local review in non-interactive sessions — it now launches the cloud review
* Fixed gateway spend metering to price Bedrock application-inference-profile ARNs and other config-mapped upstream model IDs at the configured model's rates
* Fixed mojibake when a long IDE selection was truncated mid-emoji, and a case where a tool executor error could be silently dropped
* Fixed an engine teardown race that could start and abandon a phantom turn, and made input pushed after close consistently rejected
* Fixed spurious "\[Request interrupted by user]" messages after interrupted tool calls, and an unpaired `tool_use` block left in the transcript when a tool aborted mid-response
* Fixed VoiceOver reading "new line" instead of echoing the typed space at the end of the input in `--ax-screen-reader` mode
* Fixed plugin and settings panels not moving the terminal cursor to the focused row, so screen readers and magnifiers can follow arrow-key navigation
* Fixed crashes (maximum call stack exceeded) when a deeply nested watched directory tree was deleted or moved, and when rendering deeply nested UI trees
* Fixed pull request events occasionally being lost when a session exited immediately after creating or linking a PR
* Fixed the Bedrock setup wizard failing profile verification for assume-role profiles in partitioned AWS regions and on proxy-only networks
* Fixed rare negative or incorrect turn duration measurements after a system clock adjustment by timing turns with a monotonic clock
* Fixed the "N MCP servers need authentication" startup notice over-counting claude.ai connectors that aren't connected in claude.ai
* Fixed prompt history entries being dropped or duplicated when history writes raced or failed
* Fixed a retry loop that re-sent identical doomed requests after a context-overflow error with a large thinking budget; `Ctrl+B` backgrounding now applies the same background-shell caps as other paths
* Fixed agent frontmatter hooks running from untrusted folders: hooks now require the agent file's own folder to have accepted workspace trust
* Fixed fork-session lineage being lost after compaction in headless and SDK sessions
* Fixed a resumed session failing every turn, or crashing on resume, when its history held a malformed delta attachment
* Fixed remote sessions continuing to send heartbeats after their worker was replaced, which left long-lived desktop and IDE processes retrying a rejected request every few seconds forever

**2.1.217**

July 21, 2026

**Added**

* Added emoji shortcode autocomplete in the prompt input: type `:heart:` to insert ❤️, or `:hea` for suggestions — disable with the `emojiCompletionEnabled` setting
* Added warnings when transcript writes are failing (e.g. disk full) or when session saving is off due to an inherited environment variable, instead of losing transcripts silently
* Added a cap on concurrently-running subagents (default 20, override with `CLAUDE_CODE_MAX_CONCURRENT_SUBAGENTS`) so one message can't fan out unbounded background agents

**Changed**

* Changed the login-expiry warning to appear 3 days before expiry instead of 5
* Capped the frontend-design plugin suggestion tip at 3 lifetime impressions instead of repeating indefinitely
* Changed subagents to no longer spawn nested subagents by default; set `CLAUDE_CODE_MAX_SUBAGENT_SPAWN_DEPTH` to allow deeper nesting

**Improved**

* Improved footer PR badge links to be clickable hyperlinks even when terminal support can't be detected (e.g. over ssh/tmux); set `FORCE_HYPERLINK=0` to opt out

**13 bug fixes**

* Fixed a memory leak where truncated MCP tool outputs kept the full untruncated result in memory for the rest of the session
* Fixed Windows auto-update failures that could leave `claude.exe` missing; failed updates now restore the preserved executable automatically
* Fixed background session isolation not canonicalizing symlinked working directories, which could let sessions escape their workspace folder
* Fixed auto-compact never triggering for Claude Opus 4.8 on Bedrock and `/compact` failing once over the limit
* Fixed corporate mTLS, TLS-verify, OAuth scope, and proxy settings being ignored in Claude Desktop sessions
* Fixed screen reader mode's startup announcement being cut off by the first prompt render, and the thinking status row re-rendering every few seconds to update elapsed time and token counts
* Fixed managed settings that set `OTEL_EXPORTER_OTLP_ENDPOINT` not governing all signals — lower-scope signal-specific overrides no longer redirect telemetry away from the managed endpoint
* Fixed `--resume`/`--continue` and `/resume` failing with a TypeError when a transcript has a malformed attachment entry
* Fixed Remote Control sessions not showing a pending permission prompt or dialog to viewers that connected after it appeared
* Fixed background shells sometimes becoming impossible to stop after a session is sent to the background (`/background` or `←`) or when the session exits on a heavily loaded machine, most visible on Windows
* Fixed a `CLAUDE.md` or `SKILL.md` paths frontmatter value with many brace groups OOM-killing or stalling the CLI at startup — brace expansion is now budget-bounded
* Fixed the transcript preview sitting flush against the input area when attaching to a starting background session; it now leaves the same one-line gap as the live layout, so the transcript no longer shifts when the session takes over
* Fixed `--max-budget-usd` not stopping background subagents: once the cap is reached, new spawns are denied and running background agents are halted

**2.1.216**

July 20, 2026

**Added**

* Added `sandbox.filesystem.disabled` setting to skip filesystem isolation while keeping network egress control

**Changed**

* `/context` now shows an explicit warning when the conversation exceeds the context window, and a failed `/compact` displays as an error
* `/rewind` no longer restores or deletes files through symlinks or hard links at tracked paths and reports how many paths it skipped
* Background sessions: `/mcp` and `/install-github-app` now park a "needs input" request in the agent view when no client is attached
* Updated the bundled dataviz skill: reordered the default chart palette and fixed guidance that suggested direct labels for four-series charts

**5 improvements**

* Improved the `/fork` confirmation to one line with the new session's name, `claude attach` id, and a note when the copy shares your checkout
* Improved validation of `git` and `gh` command arguments in the PowerShell tool
* Improved the `/ultrareview` diff-too-large error to show configured limits, measured diff size, and largest contributing files
* Improved `/code-review ultra` empty-diff message to name the exact base ref and suggest passing an explicit base
* Improved the spend limit adjustment prompt to show the server's reason when a spend limit change is rejected

**30 bug fixes**

* Fixed a slowdown in long sessions where message normalization cost grew quadratically with the number of turns, causing multi-second stalls and slow resumes
* Fixed auto mode denying commands with "HTTP 401" classifier errors after the OAuth token expired or rotated mid-session
* Fixed AskUserQuestion telling Claude to continue even when your answer asked it to wait or explain first — free-text answers now get neutral wording
* Fixed Claude Code on the web re-asking the same question and dropping your answer after the session sat idle for a few minutes
* Fixed @-mentions silently attaching nothing after file-modifying hooks, vim dot-repeat of `c`-operators and paste, statusline running twice on resume, and resume-picker hangs on failure
* Fixed resumed background agent sessions reverting to the default agent: the agent's prompt and tool restrictions are now restored
* Fixed worktree-isolated subagents redirecting git into the shared checkout via `git -C`, `--git-dir`, or `GIT_DIR`/`GIT_WORK_TREE`
* Fixed worktree sessions landing in another project's leftover worktree when the working directory did not match the selected project
* Fixed background sessions whose worktree has no git repository being undeletable
* Fixed `claude daemon stop --any` potentially terminating an unrelated process via a stale legacy daemon lockfile
* Fixed Esc-Esc at an idle prompt not opening the rewind picker in long-running sessions with background tasks
* Fixed Bash command permission checking for compound statements with redirects inside `&&` lists or negations
* Fixed pressing Ctrl+X twice in the agent list failing to delete a session, and deleted sessions reappearing when their background worker had died
* Fixed background subagents getting cancelled when a high-priority message arrives during their startup window
* Fixed mouse and focus garbage in the terminal while a GUI editor from `/memory`, `/plan`, `/keybindings`, or Ctrl+G is open; `/memory` no longer waits for the editor to close
* Fixed Claude-in-Chrome 403-looping on reconnect when the session's OAuth token lacks a required scope
* Fixed workflow saves and scheduled-task writes following a symlink at `.claude`, which could redirect writes outside the project
* Fixed MCP re-authenticate revoking working credentials before the new sign-in succeeds, and the reconnect needs-auth message in background sessions pointing at an unusable command
* Fixed read-only commands on Windows accessing network paths without a permission prompt
* Fixed Bash command parsing of non-ASCII characters to match real shell word boundaries
* Fixed PowerShell tool permission validation of commands containing invisible Unicode characters
* Fixed dialogs in fullscreen mode stretching past the right-hand edge of their panel
* Fixed the `/config` settings list in fullscreen mode clipping its keyboard-hint footer
* Fixed the transcript-mode (Ctrl+O) footer hint wrapping on terminals narrower than 104 columns
* Fixed the Prometheus metrics endpoint (`OTEL_METRICS_EXPORTER=prometheus`) emitting invalid `# UNIT` lines
* Fixed skills and commands changed during a session not appearing in the slash menu until restart
* Fixed plugin skills with a `name` frontmatter field losing their plugin prefix in slash-command autocomplete
* Fixed telemetry misreporting permission denials: failed permission-prompt requests no longer count as user rejections, and user interrupts are now reported as user aborts instead of rejections
* \[VSCode] Fixed right-to-left text (Arabic, Hebrew, Persian) rendering in the wrong order when mixed with English or code
* Fixed cloud sessions dropping the in-flight message when the session's container restarts mid-turn — the interrupted turn now re-runs on resume instead of leaving the session unresponsive

**2.1.215**

July 19, 2026

* Claude no longer runs the `/verify` and `/code-review` skills on its own; invoke them with `/verify` or `/code-review` when you want them

**2.1.214**

July 18, 2026

**Added**

* Added the EndConversation tool: Claude can end sessions with highly abusive users or jailbreak attempts, as on claude.ai since 2025 — see [https://www.anthropic.com/research/end-subset-conversations](https://www.anthropic.com/research/end-subset-conversations)
* Added a periodic progress heartbeat for long-running tool calls that previously went silent
* Added an ISO `modified` timestamp to memory file frontmatter
* Added `message.uuid`, `client_request_id`, and `tool_source` attributes to OpenTelemetry log events for message-level correlation and tool provenance
* Added `CLAUDE_CODE_OTEL_CONTENT_MAX_LENGTH` to configure the 60 KB truncation limit on OpenTelemetry content attributes
* Added reasoning effort to the `subagentStatusLine` payload, so custom agent rows can render model and effort
* Added permission prompts for `docker` commands (including the Podman `docker` shim) carrying daemon-redirect flags (`--url`, `--connection`, `--identity`, and Podman's remote mode) that previously ran without one

**Changed**

* Changed single-segment `dir/**` hook `if:` conditions to match only `<cwd>/dir`; write `**/dir/**` for any-depth matching. `deny`/`ask` permission rules keep their any-depth match.
* Changed `file` commands using `-m`/`--magic-file` or `-f`/`--files-from` to require permission instead of being auto-allowed as read-only
* Changed keep-alive connection pooling to disable after a stale-connection error, so retries open a fresh socket
* Changed SessionStart hooks to report source `"fork"` when a session begins as a fork instead of `"resume"`

**Improved**

* Improved the `claude rc` workspace-trust error in the home directory to say trust there is never saved and to suggest running from a project directory

**35 bug fixes**

* Fixed single-segment `dir/**` allow rules like `Edit(src/**)` auto-approving writes to nested `dir/` directories anywhere in the tree instead of only `<cwd>/dir`
* Fixed a permission-check bypass affecting commands run in Windows PowerShell 5.1 sessions
* Fixed Bash permission checks to fail closed on file-descriptor redirect forms that bash parses differently than the permission analyzer
* Fixed Bash permission checks misjudging very long commands — commands over 10,000 characters now always prompt instead of running automatically
* Fixed Bash permission checks treating zsh variable subscripts and modifiers in `[[ ]]` comparisons as inert text — these commands now prompt for approval
* Fixed Bash permission checks to no longer auto-approve certain `help` and `man` commands that could run unsafe options, command substitutions, or backslash paths
* Fixed permission prompts on remote sessions that could proceed before the local confirmation dialog
* Fixed a crash when a feature flag evaluates to null, and a bug where a malformed flag payload could wipe the cached feature flags
* Fixed Bash tool killing the Claude session when a `pkill -f` pattern accidentally matched the CLI's own process (Linux)
* Fixed unbounded memory growth when `--settings` points at a device file or multi-GB file; oversized (>2 MiB) settings files now fail at startup with a clear error
* Fixed streaming turns failing with "Socket is closed" behind corporate proxies on Windows
* Fixed stream-json output truncation at exit for slow-reading SDK/pipeline consumers; the exit drain now scales with queued bytes instead of a flat 2s cap
* Fixed scheduled tasks refusing their own configured prompt as untrusted input — the fired prompt is now delivered as the session's assigned task
* Fixed PowerShell tool commands hanging until timeout when a child process waited on standard input (Windows)
* Fixed Python scripts under the PowerShell tool crashing with UnicodeDecodeError when reading non-UTF-8 data from standard input (Windows)
* Fixed Python scripts run via the PowerShell tool crashing with UnicodeEncodeError on non-ASCII output, and PowerShell 7 error messages containing raw ANSI escape sequences (Windows)
* Fixed the PowerShell tool reporting `where.exe`, `fc.exe`, and `diff.exe` as errors when they return a valid negative answer (Windows)
* Fixed `>` and `>>` under the PowerShell tool on Windows PowerShell 5.1 writing UTF-16LE files that other tools couldn't read as UTF-8
* Fixed a displaced background daemon deleting its successor's control socket on shutdown, which made the next client kill the healthy replacement daemon
* Fixed background sessions parked with `←` or `/background` and left idle keeping the background daemon and a worker process alive indefinitely
* Fixed completed background sessions being impossible to remove via `claude rm` or the agent view once the background service had gone idle
* Fixed background sessions dispatched from a non-git folder being impossible to delete from the agents view
* Fixed reopening a stopped background session failing to restore its saved conversation when an unreadable folder exists in the session store
* Fixed the Remote Control "session ready" push notification firing for sessions where Remote Control was not explicitly enabled
* Fixed `/install-github-app` and the `/mcp` settings menu being blocked in agent-view sessions — they're now refused only in background sessions with no terminal attached
* Fixed plugins enabled via the `--settings` CLI flag not loading (regression since v2.1.181)
* Fixed feature flags going stale in long-running sessions after the OAuth token rotates
* Fixed `/ultrareview` refusing to run in repos with no merge base — it now offers to review all tracked files
* Fixed `claude update` and `claude doctor` hanging silently, and the `/status` System diagnostics section going blank, when a shell-config path is a directory
* Fixed memory frontmatter values being silently truncated at an inline `#` when memory files are saved
* Fixed session cost and token telemetry double-counting on streams that emit multiple cumulative `message_delta` frames
* Fixed a spurious "check your network" warning that appeared while the advisor was thinking
* Fixed hooks with exit code 2 not blocking as documented when the hook's stdout JSON fails schema validation
* Fixed OTel log events emitted outside the turn's async context missing the interaction span's trace context
* Fixed MCP transient errors during prompts/resources refresh clearing the server's slash commands and resources

**2.1.212**

July 17, 2026

**Added**

* Added `claude auto-mode reset` to restore the default auto-mode configuration, with a confirmation prompt (pass `--yes` to skip)
* Added a session-wide limit on WebSearch tool calls (default 200, tunable via `CLAUDE_CODE_MAX_WEB_SEARCHES_PER_SESSION`) to stop runaway search loops
* Added a per-session cap on subagent spawns (default 200, override with `CLAUDE_CODE_MAX_SUBAGENTS_PER_SESSION`) to stop runaway delegation loops; `/clear` resets the budget

**Changed**

* `/fork` now copies your conversation into a new background session (its own row in `claude agents`) while you keep working; the in-session subagent it used to launch is now `/subtask`
* MCP tool calls running longer than 2 minutes now move to the background automatically so the session stays usable; configure the threshold or disable with `CLAUDE_CODE_MCP_AUTO_BACKGROUND_MS`
* Typing `/resume` in the agent view now opens a picker of past sessions — including sessions deleted from the list — and resumes your pick as a background session
* Reduced token usage in inter-agent messaging: `SendMessage` bodies are no longer duplicated into replayed history and tool results
* Changed `/fork` to name the copy after your prompt when the session has no title, so the row is recognizable in the agent view
* Changed bare `/btw` to reopen the side-question panel on your most recent exchange so you can browse earlier answers
* Changed the `←` footer hint to pulse `N done` for a moment when a background agent finishes while nothing needs your input
* Deprecated the Task tool's `mode` parameter (now ignored); subagents inherit the parent session's permission mode by default
* Changed Enterprise `forceLoginMethod` to be enforced for VS Code extension, SDK, `setup-token`, and `install-github-app` logins, not just the terminal
* Changed session transcripts to record the reasoning effort level on each assistant message
* Changed headless/SDK sessions to apply a `set_model` control request mid-turn; the next model round-trip uses the new model instead of waiting for the next turn
* Changed agent view / `claude agents --json`: sessions waiting on a sandbox, MCP-input, or managed-settings prompt now show as "Needs input" instead of "Working"
* Updated the auth status panel title from "Cloud authentication" to "Authentication"
* Corrected an earlier release note (2.1.200): tmux through the 3.6 series lacks synchronized output; newer tmux with support is detected automatically

**Improved**

* Improved web search and web fetch reliability by retrying 529 errors and rate-limited requests with bounded backoff
* Improved prompt caching: the mid-conversation system block now works behind LLM gateways and custom base URLs (Bedrock, Vertex, 1P)
* Improved background agent attach: cold-attaching now instantly shows the formatted transcript while the session boots, instead of a blank wait

**28 bug fixes**

* Fixed plan mode auto-running file-modifying Bash commands (e.g. `touch`, `rm`) without a permission prompt or SDK `canUseTool` callback
* Fixed worktree creation following a repository-committed symlink at `.claude/worktrees`, which could create files outside the repository
* Fixed a `continue:false` hook's halt being dropped when the tool fails or completes mid-stream, and hook infrastructure errors being misreported as user rejections
* Fixed SIGTERM during a running Bash tool orphaning the command's process tree in print/SDK mode; the CLI now aborts the turn, kills the tree, and exits 143
* Fixed `/background` and `claude --bg` failing with "EUNKNOWN: unknown error, uv_spawn" on Windows when Group Policy blocks PowerShell 5.1; the daemon now prefers PowerShell 7
* Fixed shell mode (`!`) not executing commands containing file paths while the path autocomplete popup was open
* Fixed auto-mode denial notifications rendering broken characters when a long denial reason was truncated mid-emoji
* Fixed Ctrl+J not inserting a newline in the agent view dispatch input on terminals with extended key reporting, and surfaced the newline shortcut in the `?` help overlay
* Fixed `/ultrareview` rejecting PR references like `#123`, `PR 123`, and pasted PR URLs; error hints now name the command you actually typed
* Fixed `/ultrareview <branch>` not fetching the branch from origin when it exists remotely; it now suggests the closest branch name on typos
* Fixed `/ultrareview` skipping the billing confirmation in a new conversation after `/clear`
* Fixed `/ultrareview`'s "not a git repository" error on Claude Desktop now suggesting the project's repository folder instead of terminal commands
* Fixed hosted (host-managed) sessions failing at startup when repository settings configured mTLS certs, extra CA bundles, or OAuth scopes; these transport settings are now ignored with a warning
* Fixed a spurious "File has not been read yet" error when editing a file that had been read with offset/limit before resuming a session
* Fixed `ExitWorktree` failing with "no active EnterWorktree session" after resuming a session with `--continue`/`--resume` in print/SDK mode
* Fixed the workflow agent grid staying empty for Remote Control clients that join a session mid-run
* Fixed streaming-mode control requests being marked complete before their handler finished, which could lose the request on session restart
* Fixed background sessions created with `/fork` losing their live-parent protection after a state write failure
* Fixed reopening a stopped background session from the agent view failing silently — it now resumes the session, or shows why it can't and lets you force a restart
* Fixed agent teams: a stopping teammate could send the leader duplicate idle notifications when team initialization re-ran within a session
* Fixed the plan-approval dialog footer splitting "ctrl+g to edit in `<editor>`" apart when the file path is long
* Fixed the welcome banner keeping its old panel widths after a combined width+height terminal resize in fullscreen mode
* Fixed diff previews losing their line numbers and +/- markers in narrow layouts
* Fixed @-mentions attaching nothing after a partial file read, plugin uninstall targeting the wrong marketplace, and false "Command timed out" on exit code 143
* Fixed OpenTelemetry HTTP exports being rejected with 411/400 by Azure Monitor and other endpoints that don't accept chunked transfer encoding
* Fixed OTLP event log records missing `trace_id`/`span_id` when `TRACEPARENT` is set in SDK/headless mode
* Fixed conversations with many images incorrectly failing with "Request too large" errors, and improved the error message to explain the actual cause
* Fixed web search and web fetch returning "API Error" text as search results or page content when the API was overloaded

**2.1.211**

July 15, 2026

**Added**

* Added `--forward-subagent-text` flag and `CLAUDE_CODE_FORWARD_SUBAGENT_TEXT` environment variable to include subagent text and thinking in stream-json output

**Changed**

* Hardened synced skill/plugin directory naming on Windows and kept CCR web fetch/search proxies working after `/clear`
* Updated integer environment variables (timeouts, token budgets, retry counts) to accept scientific notation and digit-separator spellings like `1e6` and `64_000`
* Updated documentation links to the current docs sites
* Changed "always allow" permission rules to save at the repository root, so approvals granted in a git worktree persist across sessions and worktrees
* Changed `/usage-credits` to ask for confirmation before sending a request to organization admins
* Changed Vim mode `s` and `S` (substitute char/line) to work in NORMAL mode, matching vim behavior
* \[VSCode] Updated the Remote Control banner to describe what it does
* Claude in Chrome: hardened file-upload path validation
* Claude in Chrome: `save_to_disk` on screenshot actions now writes the image to disk and returns the path; previously it did nothing

**Improved**

* Improved terminal layout and rendering performance
* Improved background agent result reporting — Claude now reports the status of still-running agents and waits for the real completion instead of fabricating results
* Improved the memory index over-limit warning to measure only loaded content, excluding frontmatter and HTML comments

**24 bug fixes**

* Fixed permission previews relayed to chat channels not neutralizing bidirectional-override, zero-width, and look-alike quote characters, so tool inputs cannot visually alter the approval message
* Fixed auto mode overriding a PreToolUse hook's `ask` decision for unsandboxed Bash — a hook `ask` now floors the decision at a prompt
* Fixed parallel Claude Code sessions all logging out simultaneously after wake-from-sleep when many sessions share one credential store
* Fixed plugin MCP servers not reconnecting after an idle web session woke, leaving MCP calls failing until the next message
* Fixed Claude Code on Vertex and Bedrock attempting the default Opus model at startup and printing a spurious fallback notice when a model is explicitly configured
* Fixed subagents spawned with an explicit model override reverting to the parent's model when resumed or sent a follow-up message
* Fixed nested `.claude/rules/*.md` files loading even when setting sources exclude project settings
* Fixed file upload validation: filenames ending in a DOS device suffix (`.prn`) or trailing dot are now accepted, and files with multiple hard links are refused
* Fixed file uploads to Claude in Chrome from remote and CLI sessions
* Fixed edits that leave the input as "?" being silently swallowed and toggling the shortcuts panel
* Fixed a startup hang when the Claude in Chrome extension is enabled but Chrome is not running
* Fixed a 300ms delay revealing async content (Settings tabs, Stats, diff views, and other loading states)
* Fixed reopening a just-stopped background session from the agents view starting a blank conversation under the same session id
* Fixed `/loop` hiding the session from `/resume` after a single use
* Fixed screen reader users losing the audible terminal bell after `/terminal-setup` or onboarding terminal setup
* Fixed background jobs on LLM gateway auth (`ANTHROPIC_AUTH_TOKEN` + `ANTHROPIC_BASE_URL`) coming back "Not logged in" after the daemon respawns them
* Fixed `claude agents` jobs becoming permanently undeletable when git no longer recognizes their worktree — the row now shows why the delete was refused instead of silently reappearing
* Fixed `/clear` not resetting the session cost counter — the statusline's cost now starts at \$0 after `/clear`
* Fixed Claude in Chrome setup pages failing to open in the browser on Windows
* Fixed headless print-mode sessions on Windows crashing or silently exiting when stdin is unreadable
* Fixed background session titles in the agents view showing the naming model's refusal text when the prompt contains a link
* Fixed background agents killed by the user auto-respawning, and revived agents re-running stale prompts from old sessions
* Fixed routines with no schedule reporting a next run time in the year 1
* Fixed a prompt-caching regression on Bedrock, Vertex, Mantle, and Foundry that billed the trailing system context block as fresh input tokens on every request.

**2.1.210**

July 14, 2026

**Added**

* Added a live elapsed-time counter to the collapsed tool summary line so long-running tool calls visibly tick instead of looking stuck
* Added a startup warning for `Write(path)`, `NotebookEdit(path)`, and `Glob(path)` permission rules — use `Edit(path)` or `Read(path)` instead

**Changed**

* Hardened the Agent tool against indirect prompt injection via content a subagent read
* Memory writes that leave a MEMORY.md index over its read limit now produce an explicit error instead of silent truncation
* Screen reader mode now announces permission mode changes aloud when cycling modes with Shift+Tab
* The agents footer hint now shows how many background agents are waiting on your input, with a brief color emphasis when the count changes
* Agent view: the session you pressed ← from stays visibly marked even after mouse hover or arrow keys move the selection
* Fable temporarily shows as unavailable in the advisor picker while a server-side issue causing Fable advisor failures is fixed

**Improved**

* Improved the Bash/PowerShell tool message when a command hits its timeout and is auto-backgrounded, so the model can distinguish a hang from an explicit background request
* Improved auto mode: the permission classifier now defaults to Sonnet 5 for external sessions, validated on the session's first request and pinned for the session
* Improved the bundled dataviz skill's chart color validation with perceptual OKLab color difference and recalibrated color-blindness thresholds

**22 bug fixes**

* Fixed `isolation: 'worktree'` subagents being able to run git-mutating commands against the main repo checkout instead of their own isolated worktree
* Fixed the `ultracode` keyword opt-in firing on non-human-originated input such as webhook payloads and relayed PR comments
* Fixed a rendered text fragment leaking into crash telemetry when a UI component returned content outside a styled text element
* Fixed paste markers leaking into external editors opened from Claude Code, which could appear as stray È/É characters around pasted text
* Fixed `claude attach` sometimes failing with "job not found" or "agent is still starting" errors during session transitions — attach now waits for the daemon to settle, and terminal resizes during a slow attach are applied once it completes
* Fixed a session crash when a tool's result renderer returned a numeric bigint value or plain text instead of a UI element
* Fixed a hook callback timeout being misreported to the model as a user rejection, which made unattended sessions stop and wait
* Fixed Claude assuming a `cd` took effect after its command was moved to the background; the tool result now states the working directory is unchanged
* Fixed plugin-provided MCP servers being torn down when MCP servers are re-synced mid-session
* Fixed plan approvals without edits being labeled "(edited by user)" and overwriting the plan file with a stale snapshot
* Fixed `/doctor` skipping its auto-mode-default proposal on Bedrock, Vertex, and Foundry, where auto mode no longer needs an opt-in
* Fixed Grep content mode claiming "No matches found" when paginating past the end of results
* Fixed unmatched `$1`/`$2` positional placeholders in skills and commands being silently stripped; they are now preserved verbatim
* Fixed plugin cache writes leaving temp files behind on failure and failing on locked-file renames on Windows and network filesystems
* Fixed background workers crash-looping when a client resets its connection to the background service
* Fixed `claude agents --effort ultracode` not reaching dispatched sessions; the value was silently dropped
* Fixed pressing ← to open the agents view dropping the task tracker when returning to the session
* Fixed the agents dashboard retaining pasted images from abandoned reply drafts after their session was deleted
* Fixed killed background sessions leaving a permanent `git worktree lock` behind; the periodic sweep now releases locks whose owning process is gone
* Fixed SDK MCP servers registered via an `initialize` control request waiting until the next turn to start connecting
* Fixed returning to the agents view from a session leaving overlapping ghost frames with `CLAUDE_CODE_DISABLE_ALTERNATE_SCREEN=1`
* Fixed late-appearing `.claude/*` symlinks not being reconciled into the sandbox deny-write list

**2.1.209**

July 14, 2026

* Fixed /model and other dialogs being blocked in `claude agents` background sessions (reverts an overly broad guard)

**2.1.208**

July 14, 2026

**Added**

* Added screen reader mode: opt-in plain-text rendering for screen reader users. Run `claude --ax-screen-reader`, set CLAUDE_AX_SCREEN_READER=1, or add "axScreenReader": true to settings.
* Added `vimInsertModeRemaps` setting: map two-key insert-mode sequences like `jj` to Escape in vim mode
* Added `CLAUDE_CODE_PROCESS_WRAPPER`: agent view and the background service now honor a corporate launcher by running every Claude Code self-spawn through a required wrapper executable
* Added mouse-click support for multi-select menus and "Other" input rows in fullscreen mode

**Changed**

* Changed the Fable 5 usage-credits consent prompt to start with the decline option focused
* Reduced per-tool-call CPU overhead in print/SDK sessions with many MCP tools by caching tool-pool assembly (up to 7x faster tool rounds at high tool counts)
* Reduced memory usage by bounding the file edit read cache to 16 MB instead of pinning up to 1,000 full files
* Reduced session transcript size (up to 79x in edit-heavy sessions) and bounded checkpoint disk usage by pruning superseded file-history backups
* Reduced memory usage when resuming sessions with background agents or forks spawned from large conversations
* Completed background agents now stay listed in `/tasks` until cleanup instead of vanishing the moment they finish
* Attaching to a stopped background agent now shows its transcript immediately while the session warms up, instead of a blank "Session is starting" screen
* Background sessions: an older daemon no longer silently restarts workers spawned by a newer version onto the older binary
* Agent view: Ctrl+X now deletes renamed-branch worktrees, never destroys unpushed commits, keeps the session row when a worktree is kept, and reused worktree names reset to the current base
* Catastrophic removals (e.g. `rm -rf ~`) in commands containing `$(…)`/backticks/`<(…)` now prompt in `--dangerously-skip-permissions` and auto mode, matching the plain form
* `/install-github-app` and the `/mcp` settings menu no longer open in background sessions
* MCP servers configured with an empty URL now show as "not configured" in `/mcp` instead of a config error
* `/usage` now shows your last-known usage bars with an "as of" note when the usage endpoint is rate-limited, instead of an error screen

**Improved**

* Improved input responsiveness while agent task lists update — task updates no longer re-render the entire UI

**28 bug fixes**

* Fixed fast mode staying off after switching back to a model that supports it — it now restores automatically when enabled in settings
* Fixed replies typed to a background agent being lost when delivery fails — the text is now saved and delivered when the session restarts
* Fixed background-session attach failing permanently ("Couldn't start the background daemon") after an update replaced the binary a running `claude agents` process was launched from
* Fixed the context window (and auto-compact indicator) briefly resetting to 200k after the CLI auto-updates, causing a false "100% context used" when resuming long-context sessions
* Fixed supervised and background sessions crashing when a server closed an HTTP/2 connection with a GOAWAY while requests were in flight
* Fixed truncated stream-json/JSON output and missing result message when piping large responses from `claude -p`
* Fixed `CLAUDE_CODE_MAX_OUTPUT_TOKENS` and similar env vars silently using the mantissa of scientific-notation values (`1e6` became `1`)
* Fixed very large markdown tables stalling rendering or using excessive memory; tables over 200 rows show the first 200 with a "… N more rows" notice
* Fixed the Edit tool failing on files modified after reading when the target text still matches uniquely
* Fixed Read reporting empty files as "shorter than offset", Grep silently returning "No files found" for invalid regex patterns, Grep count mode under-reporting totals when paginated, and Glob crashing with an unclear error when the pattern, path, or working directory contained a null byte
* Fixed `apiKeyHelper` script failures being hidden behind a generic 401 after \~10 silent retries; the script's own error is now shown within 3 attempts
* Fixed Bedrock streaming requests failing with a misleading "Truncated event message received" when a gateway transforms the response — the error now names the content-type and points at the proxy
* Fixed `/upgrade` showing a login flow instead of the upgrade URL when the browser fails to open
* Fixed stream-json input killing the session on blank CRLF or whitespace-only lines from Windows-style SDK hosts
* Fixed headless stream-json sessions hanging permanently when a `control_request` carried a non-string `set_model` payload; the CLI now answers with an error response
* Fixed repeated "No completion record was found" notices on session resume — orphaned background tasks now collapse into a single summary
* Fixed Remote Control clients attaching to a terminal-hosted session not seeing background agents and workflow progress until a task started or stopped
* Fixed the Agent tool launching with no tools when a subagent's `tools` list resolves to nothing — it now returns a clear error naming the unrecognized entries
* Fixed `/usage` showing stale cached bars over fresher data, and `/mcp` not reclassifying placeholder servers after config edits
* Fixed "Change directory" in SDK hosts (e.g. Claude Desktop) failing with "A turn is in progress" on idle sessions that have a running background task
* Fixed the workflow save dialog showing `~/.claude/workflows/` instead of the `CLAUDE_CONFIG_DIR` location for user-scope saves
* Fixed `/release-notes` adding the viewed notes to the model's context — "Show all" previously injected the entire changelog into every subsequent request
* Fixed a memory leak in the agent view where pasted images were retained for the screen's lifetime after sending peek replies
* Fixed SDK sessions losing agents defined via the initialize request when a plugin refresh ran before the client attached
* Fixed several memory leaks in long sessions: MCP stdio server stderr accumulating up to 64 MB per server, LSP documents staying open indefinitely (now LRU with 50-doc cap), async hook output retained after backgrounding, and unbounded growth in headless/SDK sessions from large tool-result payloads
* Fixed a memory blowup when reading files with extremely long single lines using offset/limit — the read now returns a clean error instead of loading the whole line
* Fixed multi-second per-turn slowdowns in sessions with many permission deny/ask rules — rule matchers are now compiled once and cached
* Fixed Bedrock auth failing with "Session token not found or invalid" for AWS SSO profiles whose sso_region differs from the Bedrock region (2.1.207 regression)

**2.1.207**

July 11, 2026

**Changed**

* Auto mode is now available without `CLAUDE_CODE_ENABLE_AUTO_MODE` opt-in on Bedrock, Vertex AI, and Foundry; disable via `disableAutoMode` in settings
* Changed Bedrock, Vertex, and Claude Platform on AWS to default to Claude Opus 4.8
* Changed auto mode to no longer read `autoMode` from `.claude/settings.local.json` (repo-resident); use `~/.claude/settings.json` instead
* Plugin hooks/monitors/MCP headersHelper: `${user_config.*}` in shell-form commands is now rejected (shell-injection fix). Hooks: use exec form (`args` array) or `$CLAUDE_PLUGIN_OPTION_<KEY>`; monitors and headersHelper: read the value inside the script (config file or the server's `env` block).
* Plugin option values (`pluginConfigs`) are no longer read from project-level `.claude/settings.json`; only user, `--settings`, and managed settings are honored

**Improved**

* Improved agent view: pasting the same text again now expands the collapsed `[Pasted text #N]` placeholder instead of adding a second one
* Improved agent view: blocked session peeks now lead with the question and show a worded staleness clock (`waiting 3m`) instead of the same timestamp twice

**17 bug fixes**

* Fixed the terminal freezing and keystrokes lagging while streaming responses containing very long lists, tables, paragraphs, or code blocks
* Fixed remote managed settings from a non-interactive run (`claude -p`, the SDK) being permanently recorded as consented without ever showing the security consent dialog
* Fixed spurious prompt-injection warnings triggered by benign system-generated conversation updates
* Fixed the auto-updater overwriting a custom launcher script or symlink at `~/.local/bin/claude` on every release; `/doctor` now reports an externally managed launcher
* Fixed compound commands with `cd` prompting for permission when the only output redirect was to `/dev/null`
* Fixed the transcript jumping above the start of the answer when a response finishes streaming
* Fixed `extensions.worktreeConfig` being left in the repo's `.git/config` (breaking go-git tools like `tea`) after the last `worktree.sparsePaths` worktree was removed
* Fixed malformed bracket patterns in rules globs, skill paths, `.ignore`, and `.worktreeinclude` breaking file reads, file suggestions, and worktree creation
* Fixed a crash loop in agent teams where a malformed teammate mailbox message caused repeated errors every second until the mailbox file was manually deleted
* Fixed background sessions auto-named by accepting a plan not showing that name on their agent-view row
* Fixed background sessions that entered a git worktree resuming blank after a cold reopen from the agent list
* Fixed Remote Control task status updates being lost when the connection recovered from a network interruption or credential refresh
* Fixed Remote Control sessions hosted by the desktop app not showing background agent and workflow progress on mobile and web
* Fixed Deep research runs labeling every Fetch-phase agent "unknown" — chips now show the source hostname
* Fixed Bedrock repeatedly requesting fresh AWS SSO credentials from IAM Identity Center on every API request
* Fixed an indefinite hang on Windows when AWS credential resolution stalls (e.g. a stuck `credential_process`): the 60-second stall guard now fires instead of waiting forever.
* Fixed `/usage-credits` amount inputs silently stripping malformed values (e.g. a pasted timestamp) to digits; malformed amounts are now rejected with an error, and amounts over \$1,000 require a typed confirmation

**2.1.206**

July 9, 2026

**Added**

* Added directory path suggestions to `/cd`, matching `/add-dir` behavior
* Added a `/doctor` check that proposes trimming checked-in `CLAUDE.md` files by cutting content Claude could derive from the codebase

**Changed**

* `/commit-push-pr` now auto-allows `git push` to the repo's configured push remote (`remote.pushDefault`, or the sole remote when only one is configured) in addition to `origin`
* Gateway: `/login` now supports Anthropic-operated public gateway endpoints
* `EnterWorktree` now asks for confirmation before entering a git worktree outside the project's `.claude/worktrees/` directory
* Background agents now upgrade to a new version in the background right after a Claude Code update, instead of paying a slow stale-session upgrade when you attach
* Changed agents view: Ctrl+X now permanently removes a completed session, and sessions no longer render twice; deleted background jobs stay deleted

**Improved**

* Improved `/code-review` findings quality on claude-opus-4-8 across all effort levels
* Improved agents view: status column now uses full terminal width instead of truncating at 64 characters

**18 bug fixes**

* Fixed an expired login failing every model with a misleading "There's an issue with the selected model" error instead of prompting to run `/login`
* Fixed `claude --resume` and `--continue` not responding to keyboard input on startup
* Fixed MCP servers configured via `--mcp-config` or `.mcp.json` ignoring a per-server `request_timeout_ms`, which caused long-running MCP tool calls to time out at the 60s default in fresh sessions
* Fixed `CLAUDE_CODE_EXTRA_BODY` being silently ignored by `claude agents` / `--bg` background workers; the shell-exported override now follows the dispatching session
* Fixed OAuth MCP servers requiring manual re-authentication after a single failed token refresh
* Fixed `--permission-prompt-tool` pointing at an MCP server crashing with "MCP tool not found" on cold start before the server finishes connecting
* Fixed `/model` picker rows printing a price for a different model than the row named, and stopped quoting first-party list prices on providers that don't bill them
* Fixed server-provided model rows being misplaced in the `/model` picker when an entitlement or allowlist restriction drops the row they were positioned against
* Fixed desktop sessions getting stuck showing "running" after a slash command was sent mid-turn
* Fixed keyboard input being ignored in the agents view when a setup prompt appeared before a bare `claude --resume` on Windows
* Fixed `claude rm` leaving the removed job in the daemon roster, causing the row to reappear in `claude agents`
* Fixed `/remote-control` showing "Unknown command" when logged out — it now explains how to sign in
* Fixed left arrow not stepping back out of a phase or agent in the workflow detail view
* Fixed `/status` listing the same broken-install warning twice
* Fixed false "disused plugin" tips and skewed disuse telemetry for LSP plugins
* Fixed `/doctor`'s update check to compare Homebrew installs against their cask's channel instead of the settings channel
* Fixed the fullscreen jump-to-bottom pill suggesting Ctrl+End on macOS, not showing rebound chords, and wrapping over the transcript
* Bedrock: fixed a multi-minute startup hang when using an `awsCredentialExport` helper on networks with restricted egress

**2.1.205**

July 8, 2026

**Added**

* Added an auto mode rule that blocks tampering with session transcript files

**Changed**

* Auto-update binary downloads now stream to disk instead of buffering in memory, cutting the updater's peak memory usage by roughly 400 MB
* Background task notifications now explicitly state that no human input has occurred, preventing fabricated in-transcript approvals from being acted on
* `/doctor` is now a full setup checkup that can diagnose and fix issues; `/checkup` is its alias
* Reserved the "Claude Browser" MCP server name (alongside "Claude Preview") ahead of the Claude Desktop pane rename; user-configured MCP servers can no longer register under either name

**Improved**

* Improved auto mode to ask before running `rm -rf` on a variable it can't resolve from context
* Improved agent view: sessions that edit, merge, comment on, or push to an existing PR now link it in `claude agents`
* Improved agent view: rows now show a colored state word and a classifier-written headline instead of raw tool call text, and the peek opens with full status including the exact ask for blocked sessions

**15 bug fixes**

* Fixed `--json-schema` silently producing unstructured output when the schema was invalid, and schemas using the `format` keyword being rejected
* Fixed a message sent while Claude was working being silently lost when the turn ended at the `--max-turns` limit
* Fixed Windows worktree removal deleting files outside the worktree when an NTFS junction or directory symlink existed inside it
* Fixed background agents staying shown as "failed" or "completed" in the agent list after being resumed with `SendMessage`
* Fixed background jobs flipping from "needs input" back to "working" in the agent list when the agent's turn contained no readable text
* Fixed `claude attach` erroring when a background agent was mid-upgrade restart instead of waiting for it to come back
* Fixed session-to-PR linking missing a PR created in a Bash call whose output exceeded the 30K inline limit
* Fixed `claude mcp add-from-claude-desktop` getting stuck when a server name contains unsupported characters; invalid names are now reported and remaining servers still import
* Fixed a plugin LSP server that fails to initialize preventing a valid LSP server from another plugin handling the same file extension
* Fixed a Windows crash when the directory Claude was launched from is deleted, locked, or unmounted while a command is running
* Fixed a crash when a file watcher was closed while a directory scan was still in flight
* Fixed project verify skills being rewritten on every session instead of only when a documented command changed
* Fixed the agent view rendering one line too high and clipping its header when the job list slightly overflowed the screen
* Fixed background tasks in the web and mobile Remote Control panels showing stale "Running" status by forwarding full task state on every membership change
* Fixed Cowork VM-mode local-agent sessions failing to start with "Not logged in · Please run /login" on CLI 2.1.203+

**2.1.204**

July 8, 2026

* Fixed hook events not streaming during SessionStart hooks in headless sessions, which could cause remote workers to be idle-reaped mid-hook

**2.1.203**

July 7, 2026

**Added**

* Added a warning when your login is about to expire, so you can re-authenticate before background sessions are interrupted
* Added a grey ⏸ badge to the footer when in manual permission mode, making the active mode always visible
* Added the session's additional working directories to MCP `roots/list`, with `notifications/roots/list_changed` sent when the set changes
* \[VSCode] Added a Settings toggle for "Enable Remote Control for all sessions"

**Changed**

* Reduced binary size by \~7 MB and startup memory by \~7 MB by loading a large bundled dependency lazily instead of inlining it
* Changed left arrow to no longer close the background tasks, diff, and workflow detail views — press Esc instead
* Changed the empty `claude agents` view to always show the organized sections (Needs input / Working / Completed) with descriptions
* Removed the startup "claude command missing or broken" warnings — they now appear in `/doctor` and `/status` instead
* Removed a redundant navigation hint from the `claude agents` footer

**Improved**

* Improved responsiveness while long responses stream: live-preview updates no longer re-render the whole screen
* Improved subagent behavior: agents are now less likely to re-delegate their entire task to another subagent

**26 bug fixes**

* Fixed opening or switching background agent sessions on macOS stalling for 15–20 seconds due to a false low-memory detection (regression in 2.1.196)
* Fixed background sessions becoming permanently unresponsive to attach, replies, and stop when the daemon's session token went stale — the session now recovers automatically
* Fixed returning to `claude agents` silently stopping running subagents and re-running the prompt from scratch — their work now carries over
* Fixed a memory and per-turn CPU regression in interactive sessions: the context-usage indicator no longer re-analyzes the entire transcript after every turn
* Fixed background agents inheriting a stale `PATH` from the daemon instead of the dispatching shell, causing missing tools on Windows
* Fixed background and agent-view sessions dropping a shell-exported `ANTHROPIC_BASE_URL`, which sent API keys to the default endpoint and failed with 401
* Fixed Bash failing with "argument list too long" in repos with many git worktrees
* Fixed worktree-isolated subagents sometimes running shell commands in the parent checkout instead of their own worktree
* Fixed worktree creation rejecting nested repositories in multi-repo workspaces, leaving background sessions unable to isolate and edit
* Fixed background agents crash-looping when their working directory was deleted, replaced by a file, or became an invalid path — they now fail once with a clear error
* Fixed a background daemon auto-upgrade failure silently killing all running background sessions
* Fixed `TaskStop` and `TaskOutput` failing to find background agents spawned by another agent — errors now list running agents by id and description
* Fixed the `claude agents` composer discarding your typed message when a slash command isn't available there
* Fixed the agent list crashing when opening a stopped session whose conversation was already open in another session
* Fixed background sessions showing "Needs input" in the agent list after the question was already answered
* Fixed background agent startup failures showing only "exit_with_message" instead of the actual error
* Fixed background sessions ignoring `effortLevel` changes in settings.json when forked through the daemon
* Fixed attached background sessions ignoring `CLAUDE_CODE_DISABLE_MOUSE` and `CLAUDE_CODE_DISABLE_MOUSE_CLICKS` opt-outs
* Fixed `/exit` incorrectly warning about running background agents after all named agents had completed
* Fixed background sessions started from a non-git directory unable to edit files when a `WorktreeCreate` hook was configured
* Fixed the `@` directory picker in `claude agents` not showing registered git worktrees
* Fixed background task output on Windows being permanently replaced by an empty file after `/clear`
* Fixed content jumping when scrolling up through long transcript history
* Fixed the terminal flickering and jumping while typing in bash mode when a shell-history suggestion was shown
* Fixed literal `^[[I` / `^[[O` escape codes being printed when reattaching to a background session
* Fixed LSP-only plugins being incorrectly flagged for disuse when their language servers deliver diagnostics or answer navigation requests

**2.1.202**

July 6, 2026

**Added**

* Added a "Dynamic workflow size" setting in `/config` for controlling how large Claude generally makes dynamic workflows (small/medium/large agent counts) — an advisory guideline, not an enforced cap
* Added `workflow.run_id` and `workflow.name` OpenTelemetry attributes to telemetry emitted by workflow-spawned agents, so a workflow run's activity can be reconstructed from OTel data

**Changed**

* Changed `/review <pr>` back to a fast single-pass review; use `/code-review <level> <pr#>` for the multi-agent review at a chosen effort level

**Improved**

* Improved `/workflows` agent list layout: wider titles, a dedicated time column, shorter model names, and no per-row tool-call counts
* Improved MCP error messages: clearer error when a server config has `url` but no `type`, suggesting `"type": "http"` instead of the misleading "command: expected string"

**13 bug fixes**

* Fixed a crash in the inline Ctrl+R history search when accepting or cancelling while the search was still scanning the history file
* Fixed `/rename` on background sessions being reverted when the job restarts, which broke addressing the session by its new name
* Fixed transient mTLS handshake failures when settings were re-applied during an in-place client certificate rotation
* Fixed commands sent from Remote Control (mobile/web) into an interactive session failing with "Unknown command"
* Fixed images and files sent from the Remote Control mobile or web app without a caption being silently dropped
* Fixed the sign-in URL printed by `claude auth login` and `claude mcp login --no-browser` not being reliably clickable when it wraps over SSH — it is now emitted as a single hyperlink
* Fixed opening a chat from `claude agents` sometimes failing with "currently running as a background agent" followed by a worker crash/respawn loop
* Fixed workflow scripts with unicode quote escapes in strings being corrupted before parsing; workflow parse errors now show the offending line instead of always blaming TypeScript
* Fixed voice dictation retrying in an unbounded loop when the microphone or audio recorder fails — repeated capture failures now pause voice input
* Fixed `/remote-control` sessions showing the wrong permission mode in the mobile and web apps
* Fixed resuming a session by name, or opening the resume picker, taking minutes and using a large amount of memory in repositories with many git worktrees
* Fixed installer and updater downloads failing immediately with "aborted" when a proxy or network drops the connection mid-download — transient connection drops now retry
* Fixed re-invoking an already-loaded skill appending a duplicate copy of its instructions to context

**2.1.201**

July 3, 2026

* Claude Sonnet 5 sessions no longer use the mid-conversation system role for harness reminders

**2.1.200**

July 3, 2026

**Changed**

* Changed `AskUserQuestion` dialogs to no longer auto-continue by default; opt into an idle timeout via `/config`
* Changed the "default" permission mode to "Manual" across the CLI, `--help`, VS Code, and JetBrains; `--permission-mode manual` and `"defaultMode": "manual"` are accepted alongside `default`

**Improved**

* Improved screen-reader output: decorative glyphs are now hidden, transcript symbols read as short labels, and nested tables read as `Header: value.` lines
* Improved the install script to explain when installation is killed by the system running out of memory

**13 bug fixes**

* Fixed a crash at startup when `disabledMcpServers` or `enabledMcpServers` in `.claude.json` is set to a non-array value
* Fixed background sessions silently stopping mid-turn after sleep/wake or when reopening a stalled session
* Fixed background sessions re-running a turn cancelled with Esc after a stall respawn
* Fixed background agents never starting again after a crash left a stale `daemon.lock` whose PID the OS reused
* Fixed background-agent daemon handover so a reinstalled older build can no longer take over the daemon; build recency is now judged by the version's embedded build timestamp
* Fixed background-agent roster issues: transient corruption permanently disabling orphan cleanup, older binaries not preserving fields written by newer versions, and socket auth tokens being stripped during daemon restarts
* Fixed subagents cut off by a rate limit before producing any text output returning an empty result instead of failing cleanly
* Fixed control bytes from background-agent output reaching the terminal in the agent view
* Fixed `claude agents --plugin-dir <dir>` not showing the plugin's agents and skills in the agent view when the flag is placed after `agents`
* Fixed project-scoped plugins not loading correctly from git worktrees of the same repository
* Fixed `/mcp` server list not tracking focus for screen readers and magnifiers
* Fixed voice dictation showing a misleading "Voice connection failed" message when a recording captures no audio
* Fixed rendering flicker under tmux 3.4+ by enabling synchronized terminal output

**2.1.199**

July 2, 2026

**Changed**

* Stacked slash-skill invocations like `/skill-a /skill-b do XYZ` now load all leading skills (up to 5), not just the first
* Transient server rate-limit errors (429s unrelated to your usage limit) are now retried automatically with backoff for subscribers instead of failing the turn
* `CLAUDE_CODE_RETRY_WATCHDOG` now raises the default retry count for non-capacity transient errors to 300 and lifts the cap of 15 on `CLAUDE_CODE_MAX_RETRIES`
* `claude agents` session rows now show pull-request links as bare `#N` without the redundant "PR" label

**20 bug fixes**

* Fixed SSL certificate errors (TLS-inspecting proxies, missing `NODE_EXTRA_CA_CERTS`, expired certs) burning retries before showing actionable guidance — they now fail immediately with the fix hint
* Fixed streaming responses being discarded when the API emits a mid-stream overloaded/server error after partial output — the partial is now kept with an incomplete-response notice
* Fixed subagents cut off by a rate limit or server error silently failing instead of returning their partial work to the parent
* Fixed subagents reporting API errors (e.g. usage limit reached) as successful results — the error is now reported to the parent agent
* Fixed the background-agent daemon on Linux killing itself and every running agent every \~50 seconds after an unclean shutdown left a corrupted worker record
* Fixed background agents failing to cold-start over SSH on macOS with "Could not switch to audit session" (regression in 2.1.196)
* Fixed `claude stop` being silently undone when it raced a background-agent respawn — the respawn now honors the stop
* Fixed background job progress indicators stalling for minutes while the job ran long commands
* Fixed background sessions on memory-starved machines showing a generic error — they now indicate low memory and suggest freeing resources
* Fixed remote sessions briefly flapping between Working and Idle in the agent view when a background agent completes
* Fixed idle subagents vanishing from the agent panel while other subagents were still working; surplus idle agents now collapse into an expandable summary row
* Fixed typing `/model` or `/fast` while viewing a subagent silently opening the lead's model picker — a notice now explains the command applies to the lead
* Fixed `SessionStart`, `Setup`, and `SubagentStart` hooks silently hiding stderr when exiting with code 2 — the error is now shown in the transcript
* Fixed `claude --dangerously-skip-permissions daemon <subcommand>` being treated as a chat prompt instead of running the subcommand
* Fixed `SendMessage` silently misrouting when a re-spawned agent reuses a previous agent's name — the tool now detects the mismatch and asks the caller to retarget
* Fixed opening or resuming a session with no new messages needlessly growing the transcript file
* Fixed backgrounding a session with `←` or `/background` dropping its `/color` from the agent view row
* Fixed resetting a corrupted config file from the startup recovery dialog destroying it unrecoverably — it now backs up the file first
* Fixed Claude in Chrome repeatedly opening the reconnect page when sessions run from different builds or config directories
* Fixed plan mode not prompting for state-changing browser tool calls; read-only `browser_batch` calls are now correctly auto-allowed

**2.1.198**

July 1, 2026

**Added**

* Added background agent notifications in `claude agents` — sessions that need input or finish now fire the `Notification` hook (`agent_needs_input` / `agent_completed`)
* Added `/dataviz` skill for chart and dashboard design guidance with a runnable color-palette validator
* Gateway: added Claude Platform on AWS (anthropicAws) as an upstream provider; model-not-found responses now advance the failover chain

**Changed**

* Subagents now run in the background by default, so Claude keeps working while they run and is notified when they finish (previously a gradual rollout)
* Claude in Chrome is now generally available
* Background agents launched from `claude agents` now commit, push, and open a draft PR when they finish code work in a worktree, instead of stopping to ask
* The built-in Explore agent now inherits the main session's model (capped at opus) instead of running on haiku
* Subagents and context compaction now inherit the session's extended thinking configuration, improving output quality on delegated tasks
* Keyboard shortcut hints now show opt/cmd instead of alt/super when connected from a Mac over SSH
* `/login` now opens the sign-in dialog from the `claude agents` view instead of saying it isn't available
* Subagents now treat messages from the agent that launched them as normal task direction; an agent's message is still never treated as the user's approval
* Removed the `/agents` wizard; ask Claude to create or manage subagents, or edit `.claude/agents/` directly

**Improved**

* Improved focus mode: subagents launched in a turn now appear in its activity summary, and completed background notifications fold into a single count
* Improved syntax highlighting accuracy in code blocks, diffs, and file previews by upgrading to highlight.js 11
* Improved API retry UX: the error reason is now shown after the second attempt, and a status page link replaces the spinner tip when the API is overloaded

**18 bug fixes**

* Fixed brief network drops mid-response aborting the turn — transient errors like ECONNRESET now retry with backoff instead of failing
* Fixed excessive background classifier requests when sandboxed processes repeatedly accessed the same network host
* Fixed background tasks in web, desktop, and VS Code task panels getting stuck on "Running" after they finish or after resuming a session
* Fixed agent teams: a teammate that dies on an API error now reports "failed" to the lead, and messaging a stuck teammate wakes it to retry immediately
* Fixed the `/diff` panel not refreshing when you switch branches or commit outside the session
* Fixed markdown tables overflowing and wrapping their right border when rendered in fullscreen mode
* Fixed Claude Platform on AWS and Mantle sessions dead-ending with "Please run /login" when the STS token expires — `awsAuthRefresh` now runs automatically
* Fixed "no route to host" for local-network hosts in macOS background agent sessions by declaring Local Network entitlements
* Fixed `/desktop` failing with "Cannot determine working directory" after entering and exiting a worktree
* Fixed background agents repeatedly showing "Reconnecting…" every \~52 seconds on macOS while the agents view was open
* Fixed pressing `←` inside `claude attach <id>` exiting to the shell instead of opening the agent view
* Fixed `claude --bg` silently creating an unattachable session when combined with `--print`/`-p`; the conflicting flags are now rejected up front
* Fixed the workflow progress view dropping the earliest agents from the list while the phase counter stayed correct in SDK and desktop-app sessions
* Fixed `.claude/rules/` conditional rules not loading when the target file is reached via a symlinked path
* Fixed Cmd+click not opening URLs in fullscreen mode in Warp on macOS
* Fixed double-click word selection in fullscreen mode to select the entire URL including the scheme
* Fixed plan mode not auto-allowing read-only tool calls when a session starts in plan mode
* Fixed `/branch` deriving its default fork name from the compaction summary instead of the first real prompt

**2.1.197**

June 30, 2026

* Introducing Claude Sonnet 5: now the default model in Claude Code, with a native 1M-token context window and promotional pricing of $2/$10 per Mtok through August 31. Update to version 2.1.197 for access. [https://www.anthropic.com/news/claude-sonnet-5](https://www.anthropic.com/news/claude-sonnet-5)

**2.1.196**

June 29, 2026

**Added**

* Added support for organization default models — admins set it in the org console; it shows as "Org default" (or "Role default") in `/model` when you haven't picked one yourself
* Added readable default names for sessions at start, making them easier to identify and message
* Added clickable file attachments in chat — Cmd/Ctrl-click reveals the file in Finder/Explorer

**Changed**

* Security: `claude mcp list`/`get` no longer spawn `.mcp.json` servers that a repo self-approved via a committed `.claude/settings.json`; untrusted workspaces show `⏸ Pending approval`
* Reduced per-frame rendering work in the terminal UI by skipping no-op subtree walks during streaming
* The streaming idle watchdog is now on by default for all providers — it aborts and retries when a response stream produces no events for 5 minutes. Set `CLAUDE_ENABLE_STREAM_WATCHDOG=0` to disable.
* Remote Control is now disabled when `ANTHROPIC_BASE_URL` points at a non-Anthropic host, matching the existing behavior under `CLAUDE_CODE_USE_BEDROCK`/`_VERTEX`/`_FOUNDRY`
* Changed opening the agents view from a foreground session to require a single `←` press instead of two, matching the behavior in background sessions

**Improved**

* Improved background session reliability: long-running commands and workflows now survive the session's process being stopped, restarted, or updated — including on Windows, where background shells are handed off instead of being killed
* Improved background agents: workers killed by a daemon restart are now automatically resumed from where they left off the next time the agents view opens
* Improved `/code-review` workflow: merged five cleanup finders into one, cutting token usage by roughly 25%

**16 bug fixes**

* Fixed waking a background job permanently deleting its conversation and re-running the original prompt when the transcript probe misread a real transcript; the file is now set aside, never deleted
* Fixed the rate-limit warning flickering off and rate-limit telemetry being over-counted when multiple parallel requests were in flight at the moment a usage limit was hit
* Fixed duplicate recap lines after a background session's turn: a schema-rejected StructuredOutput attempt no longer renders alongside its retry
* Fixed PowerShell `git diff`/`git grep`, `egrep`/`fgrep`, and quoted search patterns containing `|` being reported as failures when they exit 1, matching Bash behavior
* Fixed multiple `claude agents` side panel issues: keyboard focus getting stuck when opening an agent, background jobs losing their subagent types on every open, and sessions showing incorrect status while actively running
* Fixed `claude agents --dangerously-skip-permissions` silently falling back to auto mode instead of showing the bypass disclaimer and applying bypass mode to spawned agents
* Fixed mid-turn crash recovery for Remote sessions — sessions interrupted by a server restart now auto-resume on the next worker
* Fixed sessions moved with `/cd` reappearing in the old directory's resume list after a non-graceful exit when the old path contained special characters
* Fixed `claude plugin validate` skipping local plugins whose source is "." and stopping after the first error class
* Fixed Esc Esc at an idle prompt not opening the rewind menu (regression); use Ctrl+C or Ctrl+X Ctrl+K to stop background agents
* Fixed MCP OAuth requesting the authorization server's full `scopes_supported` catalog when no scope is specified, causing `invalid_scope` failures on GitLab self-hosted and other enterprise IdPs
* Fixed `/context` showing 0 tokens for all tool groups on Bedrock
* Fixed `/deep-research` misreporting verifier failures as "all claims refuted" instead of `unverified`
* Fixed plugin dependency version pins not being honored when the marketplace was added as a local folder path backed by a git repo
* Fixed `claude agents` session status: completed rows no longer flip between "Done" and "Needs your input", stalled agents are now labeled "Needs attention", and results that mention a PR show a clickable link
* Fixed voice dictation swallowing spaces and spuriously starting a recording during very fast typing when voice mode is enabled

**2.1.195**

June 26, 2026

**Added**

* Added `CLAUDE_CODE_DISABLE_MOUSE_CLICKS` to disable mouse click/drag/hover in fullscreen mode while keeping wheel scroll

**Improved**

* Improved voice mode on Linux: now distinguishes "no microphone" from "SoX not installed" when SoX is present but no audio capture device exists
* Improved `claude agents` completed list to fill available vertical space; on short terminals the header compacts so live sessions stay visible
* Improved Remote session startup with a provisioning checklist while the container starts

**8 bug fixes**

* Fixed hook matchers with hyphenated identifiers (e.g. `code-reviewer`, `mcp__brave-search`) accidentally substring-matching — they now exact-match. Use `mcp__brave-search__.*` to match all tools from a hyphenated MCP server.
* Fixed voice dictation on macOS capturing silence in long-running sessions after the default input device changes
* Fixed voice dictation auto-submit never firing for languages written without spaces (Japanese, Chinese, Thai)
* Fixed external plugins enabled only by project `.claude/settings.json` not requiring explicit install consent on every loader path
* Fixed `/plugin` Enable/Disable not working when a plugin's `plugin.json` `name` differs from its marketplace entry name
* Fixed background jobs disappearing from `claude agents` or losing data when written by a newer Claude Code version
* Fixed reopening a crashed background task showing a blank screen for up to 5 seconds instead of its restart
* Fixed background agent daemons running unreachable when the control socket fails to start, blocking restarts

**2.1.193**

June 25, 2026

**Added**

* Added `autoMode.classifyAllShell` setting to route all Bash/PowerShell commands through the auto-mode classifier instead of only arbitrary-code-execution patterns
* Added auto-mode denial reasons to the transcript, the denial toast, and `/permissions` recent denials
* Added `claude_code.assistant_response` OpenTelemetry log event containing the model's response text. Redacted unless `OTEL_LOG_ASSISTANT_RESPONSES=1`; when that var is unset it follows `OTEL_LOG_USER_PROMPTS`, so deployments that already log prompt content will start receiving response content on upgrade — set `OTEL_LOG_ASSISTANT_RESPONSES=0` to keep prompts-only.
* Added live file path autocomplete to bash mode (`!`)
* Added a startup notice when MCP servers need authentication, pointing at `/mcp`
* Added automatic memory-pressure reaping for idle background shell commands (disable with `CLAUDE_CODE_DISABLE_BG_SHELL_PRESSURE_REAP=1`)

**Improved**

* Improved background agents: the launch result no longer instructs Claude to "end your response" — it keeps working on other tasks while the agent runs
* Improved MCP `headersHelper` auth: the helper now re-runs and reconnects automatically when a tool call returns 401/403
* Improved plugin auto-rename: marketplace `renames` maps are now followed automatically, updating your settings to the new name
* Improved `/add-dir` message when the directory is already a working directory

**5 bug fixes**

* Fixed `/model` and other client-data-gated UI showing stale/empty state immediately after `/login`
* Fixed backgrounding (←←) spuriously cancelling with "N background tasks would be abandoned" when all running tasks carry over to the new session
* Fixed pinned background agents being re-prompted to "Continue from where you left off" after every auto-update
* Fixed backgrounding the main turn spawning a phantom "general-purpose (resumed)" subagent that re-ran the main conversation
* Fixed agent panel hiding sibling agents when viewing a subagent

**2.1.191**

June 24, 2026

**Added**

* Added `/rewind` support for resuming a conversation from before `/clear` was run

**Changed**

* Reduced CPU usage during streaming responses by \~37% by coalescing text updates to 100ms
* Reduced long-session memory growth from terminal output cache

**5 improvements**

* Improved sandbox network permission dialog: hosts you allow with "Yes" are now remembered for the rest of the session instead of re-prompting on every connection
* Improved MCP server reliability: capability discovery (`tools/list`, `prompts/list`, `resources/list`) now retries transient network errors with short backoff
* Improved MCP OAuth: discovery and token requests now retry once after transient network errors, and headless environments skip the browser popup and go straight to the paste-the-URL prompt
* Improved MCP error messages: HTTP 404 errors now show the URL and point to your MCP config
* Improved vim mode prompt-history search (NORMAL `/`) to hint how to reach slash commands

**12 bug fixes**

* Fixed scroll position jumping to the bottom while reading earlier output during a streaming response
* Fixed background agents resurrecting after being stopped — stopping an agent from the tasks panel is now permanent
* Fixed `/voice` showing a generic "not available" message when disabled by an organization's policy — it now explains the restriction
* Fixed `/login` URL opening truncated in Windows Terminal when it wraps across lines
* Fixed Cmd+click on links in fullscreen mode for Ghostty over ssh/tmux
* Fixed `claude agents` sending builtin slash commands like `/usage` to background sessions as prompt text instead of showing a hint
* Fixed `claude agents` job rows showing full filesystem paths for pasted images instead of the `[Image #N]` placeholder
* Fixed hooks with comma-separated matchers (e.g. `"Bash,PowerShell"`) silently never firing
* Fixed `/permissions` Recently-denied tab: approving a denial now persists on close instead of being silently discarded
* Fixed the agent panel jumping by one row when scrolling the roster past the overflow cap
* Fixed the welcome splash art overflowing the default 80×24 macOS Terminal window
* Fixed managed settings: `forceRemoteSettingsRefresh` now takes effect when set via MDM or file policy, and the fetch sends `Cache-Control: no-cache` to prevent proxies from serving stale responses

**2.1.190**

June 24, 2026

* Bug fixes and reliability improvements

**2.1.187**

June 23, 2026

**Added**

* Added `sandbox.credentials` setting to block sandboxed commands from reading credential files and secret environment variables
* Added org-configured model restrictions to the model picker, `--model`, `/model`, and `ANTHROPIC_MODEL`, with a "restricted by your organization's settings" message when a restricted model is selected
* Added mouse click support to select menus (permission prompts, `/model`, `/config`, etc.) in fullscreen mode

**Improved**

* Improved `/install-github-app`: GitHub Actions workflow setup is now optional — you can install just the GitHub App and skip the workflow/secret steps
* Improved `/btw` with ←/→ arrow navigation to step through earlier answers
* Improved `/plugin` to surface plugins you haven't used recently so you can clean them up

**15 bug fixes**

* Fixed `--resume` failing with "No conversation found" when the original `-p` run produced no model turns
* Fixed `--json-schema` and workflow `agent({schema})` structured output: the model can no longer re-call `StructuredOutput` indefinitely after a successful call, and follow-up turns now reliably return structured output
* Fixed remote MCP tool calls that hang with no response for 5 minutes — they now abort with an error instead of blocking indefinitely (override with `CLAUDE_CODE_MCP_TOOL_IDLE_TIMEOUT`)
* Fixed Claude Code Remote sessions taking \~2.7s longer to start after the agent proxy CA system-trust install was added
* Fixed pasted Korean/CJK text turning into mojibake in terminals that deliver paste as per-byte extended-key events
* Fixed `/update` over Remote Control hanging when a startup trust dialog would have shown
* Fixed background jobs in the agents view getting stuck in "working" indefinitely when the agent ended a turn without producing structured output
* Fixed channel connections dropping after navigating to the agents view and back, and after `/bg`, `/tui`, or `/update`
* Fixed agent stop notifications not correctly attributing who stopped the agent, and improved wording ("finished"/"stopped" instead of "came to rest")
* Fixed subagent depth tracking: resumed subagents now restore their original spawn depth, and forked subagents now count toward the depth cap
* Fixed leaked agent worktree registrations: locked `.git/worktrees/` entries from killed agents are now cleaned up automatically
* Fixed Cmd+click not opening URLs in fullscreen mode in Ghostty on macOS
* Fixed `claude --help` not listing the `--bg`/`--background` flag
* Fixed Esc, Ctrl-C, and Ctrl-D not working while `/share` is uploading
* \[VSCode] Fixed extension becoming unresponsive when resuming a large session

**2.1.186**

June 22, 2026

**Added**

* Added `claude mcp login <name>` and `claude mcp logout <name>` to authenticate MCP servers from the CLI without opening the interactive `/mcp` menu, with `--no-browser` stdin redirect support for completing over SSH
* Added status filtering (press `f`) to the `/workflows` agent detail view
* Added a "Skills" section to the `/plugin` Installed tab
* Added `teammateMode: "iterm2"` setting with a warning when auto mode cannot find the `it2` CLI
* Added "Claude Platform on AWS - refresh credentials" option to `/login` when `awsAuthRefresh` is configured

**Changed**

* `!` bash commands now trigger Claude to respond to the output automatically; set `"respondToBashCommands": false` in settings.json to keep the previous context-only behavior
* Changed `CLAUDE_CODE_MAX_RETRIES` to cap at 15; for unattended sessions, use `CLAUDE_CODE_RETRY_WATCHDOG` instead
* Changed background subagents to surface permission prompts in the main session instead of auto-denying; the dialog shows which agent is asking, and Esc denies just that tool
* Changed `/review <pr>` to use the same review engine as `/code-review medium`

**Improved**

* Improved `claude mcp get` and `claude mcp remove` to suggest the closest configured server name on a typo and truncate long server lists
* Improved memory: the agent is now reminded to compact its `MEMORY.md` index when nearing the size limit
* Improved skill frontmatter: `display-name`, `default-enabled`, `fallback`, and `metadata.*` keys now accept kebab-case, snake_case, and camelCase
* Improved malformed `SKILL.md` YAML frontmatter handling: loads the skill body with empty metadata instead of failing silently

**20 bug fixes**

* Fixed streaming requests failing with "Content block not found" or JSON parse errors after the machine wakes from sleep
* Fixed subagent transcript scroll position bleeding into the main transcript on exit
* Fixed background task previews flashing raw tool names before the agent's plan loaded
* Fixed Chrome tab-group isolation not applying when the in-product permissions gate is off for concurrent CLI sessions
* Fixed background session recaps being duplicated; the agent's own end-of-turn summary now shows as the recap line
* Fixed opening a background session from `claude agents` leaving the previous screen painted behind it
* Fixed `Agent(type)` deny rules and `Agent(x,y)` allowed-types restrictions not being enforced for named subagent spawns
* Fixed Esc and Ctrl+C not responding while background agents are still running after the main turn ends
* Fixed misaligned option numbers in permission prompts when the option text overflows
* Fixed pressing `x` on a finished subagent in the agent panel not dismissing it
* Fixed a misleading "MCP server disconnected" notice for intentionally retired tools when resuming older sessions
* Fixed `/plugin` Installed showing a "more above" indicator when already scrolled to the top
* Fixed `~~strikethrough~~` showing literal tildes in assistant messages instead of rendering as strikethrough
* Fixed `--tools` allowing feature-gated tools to slip through before flags loaded on a cold first launch
* Fixed background job status in `claude agents` showing a stale "needs input" message after replying
* Fixed a dark-theme flash when opening a background session from `claude agents` on a light terminal
* Fixed mouse-selected text staying highlighted after deleting it in `claude agents`
* Fixed session cost not showing for usage-based Enterprise and Team subscribers
* Fixed agent teams: teammates spawned via tmux/pane backends now inherit the leader's `--effort` level
* Fixed Workflow `agent({schema})` subagents looping forever on repeated schema validation failures instead of aborting after 5 attempts

**2.1.185**

June 20, 2026

* The stream-stall hint now reads "Waiting for API response · will retry in …" instead of "No response from API · Retrying in …", and triggers after 20s of silence instead of 10s

**2.1.183**

June 19, 2026

**Added**

* Added a warning when the requested model is deprecated or automatically updated to a newer model, shown on stderr in print mode (`-p`) and now also covering models set in agent frontmatter
* Added `attribution.sessionUrl` setting to omit the claude.ai session link from commits and PRs in web and Remote Control sessions
* Added `/config --help` to list all available shorthand keys for `/config key=value`

**Changed**

* Changed `/config` toggle behavior: Enter and Space both change the selected setting, and Esc now saves and closes instead of reverting
* Removed the startup "setup issues" line under the logo — run `/doctor` to see configuration issues or use `--debug`

**Improved**

* Improved auto mode safety: destructive git commands (`git reset --hard`, `git checkout -- .`, `git clean -fd`, `git stash drop`) are now blocked when you didn't ask to discard local work, `git commit --amend` is blocked when the commit wasn't made by the agent this session, and `terraform destroy`/`pulumi destroy`/`cdk destroy` are blocked unless you asked for the specific stack

**11 bug fixes**

* Fixed `thinking.disabled.display: Extra inputs are not permitted` 400 errors on subagent spawns and session-title generation for affected configurations
* Fixed WebSearch returning empty results in subagents
* Fixed the terminal cursor being stranded above the prompt after navigating history in vim mode with the native cursor enabled
* Fixed fullscreen TUI corruption (statusline mid-screen, duplicated spinner rows, merged text) in Windows Terminal under heavy nested-subagent load
* Fixed turns silently completing with no visible output when the model returned only a thinking block; Claude now re-prompts once
* Fixed user-level skills appearing multiple times in slash-command autocomplete when multiple plugins are enabled
* Fixed MCP servers requiring authentication exposing auth-stub tools to the model in headless/SDK mode
* Fixed tmux teammate panes failing to launch when the shell has slow rc-file initialization, and keystrokes typed during agent spawn leaking into the new tmux pane instead of the leader prompt
* Fixed background tasks started by a teammate being killed when the teammate finishes a turn
* Fixed scheduled task and webhook trigger deliveries being treated as keyboard input; they now classify as task notifications and can no longer approve a pending action or set the session title in auto mode
* Fixed focus mode showing "Ran N PostToolUse hooks" timing lines under each response

**2.1.181**

June 17, 2026

**Added**

* Added `/config key=value` syntax to set any setting from the prompt (e.g. `/config thinking=false`) — works in interactive, `-p`, and Remote Control
* Added `sandbox.allowAppleEvents` opt-in setting that lets sandboxed commands send Apple Events on macOS
* Added `CLAUDE_CLIENT_PRESENCE_FILE` environment variable: point it at a marker file to suppress mobile push notifications while you're at the machine

**Changed**

* Upgraded the bundled Bun runtime to 1.4
* Changed fullscreen mode URL opening to require Cmd+click (macOS) / Ctrl+click, matching native terminal behavior
* Changed the `Improved N memories` line to no longer list individual files outside verbose mode

**Improved**

* Improved streaming of long paragraphs: text now appears line-by-line instead of waiting for the first line break
* Improved auto-retry: API connection drops mid-thinking now automatically retry instead of showing "Connection closed while thinking"
* Improved the subagent panel: idle subagents auto-hide after 30s, the list caps at 5 rows with scroll hints, and keyboard hints now show in the footer
* Improved the MCP OAuth browser page to match Claude Code's visual style and auto-close on success

**29 bug fixes**

* Fixed prompt caching not reading on custom `ANTHROPIC_BASE_URL` and on Foundry due to a per-request attestation token changing every turn
* Fixed Write/Edit producing 0-byte or truncated files on network drives and cloud-synced folders
* Fixed `open`, `osascript`, and browser-based auth flows failing with error -600 on macOS by adding the Apple Events entitlement
* Fixed a startup regression (\~120ms per launch in fresh environments, introduced in 2.1.169): the first prompt no longer waits for the managed-settings fetch when no MCP servers are configured
* Fixed startup blocking with a blank terminal for up to 15 seconds when the account settings fetch is slow on a degraded network
* Fixed startup crash (`TypeError: Cannot read properties of null`) when `.claude.json` contains corrupted null project entries
* Fixed macOS TUI freezing at session start (Ctrl+C unresponsive) when Spotlight is busy reindexing
* Fixed long-running idle sessions losing their history when another Claude Code process ran the 30-day transcript cleanup
* Fixed foreground subagents spawning unbounded nested chains; they now respect the same 5-level depth limit as background subagents
* Fixed `/recap` and conversation forks using the previous model immediately after a model switch
* Fixed subagent "Thinking" duration showing the parent agent's elapsed time instead of the subagent's own
* Fixed subagents blocked on a nested agent showing a ticking elapsed time instead of "waiting" in the agent panel
* Fixed the API retry indicator ("Retrying in 0s · attempt N/10") staying on screen after the retry succeeded
* Fixed AWS `awsCredentialExport` credentials with a short remaining lifetime causing credential refreshes every minute, and now accepts the JSON shape from `aws configure export-credentials`
* Fixed `claude mcp get`/`list` showing `✓ Connected` when tools/list fails; they now show `! Connected · tools fetch failed` with the error detail
* Fixed `/remote-control` leaving a stale "connecting…" line; it now confirms in the transcript once connected
* Fixed ExitWorktree refusing to remove a clean worktree with "Could not verify worktree state" when bare `git` cannot be resolved on Windows
* Fixed settings changes (such as `/effort` or `/model`) failing with ENOENT when `~/.claude/settings.json` is a relative symlink under a symlinked `~/.claude`
* Fixed IDE selection line numbers in context reminders being off by one (IntelliJ and VS Code)
* Fixed Ctrl+C in fullscreen after a native terminal selection (modifier+drag) overwriting the clipboard with the app's prior selection
* Fixed Ctrl+V showing "No image found in clipboard" instead of pasting when the clipboard contains text
* Fixed agent creation failing with "EEXIST: file already exists" when the agents directory already exists (Windows/OneDrive)
* Fixed AskUserQuestion preview content being cut off at the dialog edge instead of word-wrapping
* Fixed AskUserQuestion multi-select questions silently dropping a typed "Other" free-text answer when submitting
* Fixed `/stats` "Most active day" and daily token chart dates showing one day early in UTC-negative timezones
* Fixed `/copy` and copy-on-select on Linux not detecting a clipboard utility installed after Claude Code started
* Fixed tab-indented code rendering with incorrect indentation in the Write (create-file) preview
* Fixed user prompts queued mid-turn not showing a full-width background highlight in the transcript
* Fixed the activity spinner's pulse dwelling on the wrong glyph size in Ghostty

**2.1.179**

June 16, 2026

* Fixed mid-stream connection drops: partial responses are now preserved instead of showing a raw error, and the spinner no longer gets stuck at "running tool"
* Fixed mouse-wheel scrolling in WSL2 under Windows Terminal and VS Code (regression in 2.1.172)
* Fixed a sandbox `denyRead`/`allowRead` glob over a large directory tree making the Bash tool description enormous and the session unusable on Linux
* Fixed the feedback survey capturing a single-digit reply as a session rating immediately after a turn completes
* Fixed the welcome screen stacking multiple promotional banners — at most one promo now shows per session
* Fixed Ctrl+O not showing the subagent's transcript when viewing a subagent
* Fixed clicking the prompt input not returning focus from the subagent/footer panel
* Fixed remote session background tasks appearing stuck as "still running" between turns
* Improved plugin loading performance in remote sessions

**2.1.178**

June 15, 2026

**Added**

* Added `Tool(param:value)` syntax for permission rules to match a tool's input parameters (with `*` wildcard), e.g. `Agent(model:opus)` to block Opus subagents

**Changed**

* Agent teams: removed the `TeamCreate` and `TeamDelete` tools. With `CLAUDE_CODE_EXPERIMENTAL_AGENT_TEAMS=1` set, every session now has one implicit team — spawn teammates directly with the Agent tool's `name` parameter, no setup step needed. The `team_name` parameter on the Agent tool is still accepted but ignored.
* Skills in nested `.claude/skills` directories now load when working on files there; on a name clash, the nested skill appears as `<dir>:<name>` so both stay available
* Nested `.claude/` directories: the agent, workflow, and output-style closest to the working directory now wins when names collide; project-scope workflow saves now target the closest existing `.claude/workflows/`
* Changed the workflow prompt keyword to use a purple shimmer highlight and trigger only on explicit phrases like "run a workflow" or "workflow:", not on any mention of the word
* `/bug` now requires a description before submitting, and no longer uses model-refusal text as the GitHub issue title

**Improved**

* Improved auto mode: subagent spawns are now evaluated by the classifier before launch, closing a gap where a subagent could request a blocked action without review
* Improved `/doctor` with consistent flat tree layout across all sections, clearer section status icons, and highlighted command names
* Improved the skill listing truncation warning to show how many skill descriptions are affected
* Improved Remote Control error messages: connection failures now show a persistent red "/rc failed" indicator in the footer, and the "not yet enabled" error now explains whether it's a gate, a check failure, stale entitlement, or org policy

**14 bug fixes**

* Fixed a crash (out-of-memory) when the CLI inherits a stale websocket/OAuth file-descriptor environment variable from a parent process
* Fixed Claude in Chrome silently failing to connect when the OAuth token belongs to a different account than the Claude Code login
* Fixed nested `.claude/skills` skills with directory-qualified names being blocked by permission prompts in non-interactive runs
* Fixed several subagent issues: viewing a subagent's transcript now shows tool results and live progress, messages sent while it finishes its turn are no longer dropped, and backgrounding a running subagent (ctrl+b) no longer restarts it from scratch
* Fixed `claude agents` workers failing with `401 Invalid bearer token` when the daemon was started from a shell with a custom API gateway via `ANTHROPIC_BASE_URL` and `ANTHROPIC_AUTH_TOKEN`
* Fixed compaction not honoring `--fallback-model`: compaction now falls back to the configured fallback model chain on overload or model-availability errors
* Fixed model requests continuing to fail with auth errors after credentials were refreshed outside the session, due to a stale cached request configuration
* Fixed background sessions created with `/bg` or `←←` after a turn finished showing "Working" forever in the agents list
* Fixed Linux sandbox failing to start when `.claude/skills` or `.claude/hooks` is a symlink
* Fixed `CLAUDE_CODE_PLUGIN_KEEP_MARKETPLACE_ON_FAILURE=1` preventing fresh marketplace installs from cloning
* Fixed MCP server-level specs (`mcp__server`, `mcp__server__*`, `mcp__*`) in subagent `disallowedTools` being silently ignored
* Fixed vim mode undo: `u` now steps through NORMAL/VISUAL-mode commands one at a time instead of merging commands in quick succession into a single undo step
* Fixed statusline links with custom URI schemes (e.g. `vscode://`) not opening when clicked in `claude agents`
* \[VSCode] Fixed pressing Esc to dismiss a CJK IME candidate window canceling the running Claude task

**2.1.176**

June 12, 2026

**Added**

* Added `footerLinksRegexes` setting for regex-matched link badges in the footer row, configurable via user or managed settings

**Changed**

* Session titles are now generated in the language of your conversation (set the `language` setting to pin a specific language)
* Background sessions now show clearer guidance when a window left open across an auto-update can't submit a reply, and `claude daemon status` explains version-skew behavior

**Improved**

* Improved Bedrock credential caching: credentials from `awsCredentialExport` are now cached until their `Expiration` instead of a fixed 1 hour

**18 bug fixes**

* Fixed `availableModels` enforcement: alias model picks can no longer be redirected to a blocked model via `ANTHROPIC_DEFAULT_*_MODEL` environment variables, and `/fast` now refuses to toggle when it would switch to a model outside the allowlist
* Fixed auto mode failing on Fable 5 for organizations without Opus 4.8 enabled — the classifier now falls back to the best available Opus model
* Fixed hook `if` conditions for Read/Edit/Write tool paths: documented patterns like `Edit(src/**)`, `Read(~/.ssh/**)`, and `Read(.env)` now match correctly
* Fixed Linux sandbox failing to start when `.claude/settings.json` is a symlink with an absolute target
* Fixed `/copy` and mouse-selection copy not reaching the system clipboard inside tmux over SSH, and tmux paste buffer not loading on versions older than 3.2
* Fixed Remote Control connecting from web/mobile silently switching the session's model
* Fixed Remote Control disconnect notifications showing a bare numeric code instead of a human-readable reason, and connection failures adding a duplicate line to the conversation transcript
* Fixed Remote Control sessions not disconnecting when you sign in to a different account
* Fixed `/cd` and worktree moves leaving the session reporting the previous directory's git branch
* Fixed `claude agents`: pressing back in one window no longer detaches other windows attached to the same session
* Fixed backgrounded sessions showing "Working" forever when `/bg` mid-turn had nothing left to continue
* Fixed background agent search by PR URL: PRs opened during scheduled wakeups or while a job was blocked now appear in `claude agents` search
* Fixed the agents view input showing no text cursor on Windows
* Fixed `claude --bg -cn <name>` not seeding the session name
* Fixed background sessions to neutralize Windows network paths in persisted state before respawn
* Fixed background-session respawn rejecting malformed resume IDs from corrupted state files
* Fixed the Windows background-service daemon not starting when `~/.claude/daemon` has the ReadOnly attribute set
* Fixed cloud sessions failing with "Could not resolve authentication method" when idle for too long before being claimed

**2.1.175**

June 12, 2026

* Added `enforceAvailableModels` managed setting — when enabled, the `availableModels` allowlist also constrains the Default model (a Default that would resolve to a disallowed model now falls back to the first allowed model), and user or project settings can no longer widen a managed `availableModels` list

**2.1.174**

June 12, 2026

**Added**

* Added `wheelScrollAccelerationEnabled` setting to disable mouse-wheel scroll acceleration in fullscreen mode
* \[VSCode] Added usage attribution to the Account & usage dialog (`/usage`) showing cache misses, long context, subagents, and per-skill/agent/plugin/MCP breakdowns over the last 24h or 7d

**11 bug fixes**

* Fixed the `/model` picker hiding the model family that Default resolves to — Opus now appears as its own row on Max/Team Premium/Enterprise plans, Sonnet on Pro/Team plans, and Opus on pay-as-you-go API accounts
* Fixed `/model` picker showing a hardcoded Sonnet version label when `ANTHROPIC_DEFAULT_SONNET_MODEL` pins a different Sonnet
* Fixed the "Fable 5 is now consuming usage credits" banner incorrectly showing for enterprise accounts with usage-based billing
* Fixed Bedrock GovCloud regions (`us-gov-*`) deriving the wrong inference profile prefix (`global` instead of `us-gov`), causing 400 errors on derived model IDs
* Fixed background sessions inheriting another session's `ANTHROPIC_*` provider env (gateway URL, custom headers, `/model` aliases) from the shell that started the background daemon
* Fixed a 1-2 second pause when exiting Claude Code shortly after a shell command was interrupted or killed on macOS and Linux
* Fixed git commit co-author attribution showing an incorrect model name for some models
* Fixed the `/advisor` dialog pre-selecting a saved advisor model that is blocked by the `availableModels` allowlist
* Fixed skill hot-reload re-sending the entire skill listing when a single skill changed; only changed skills are now re-announced
* Fixed Workflow tool `agent()` subagents missing per-agent attribution headers
* Fixed pre-warmed background workers failing with "Could not resolve authentication method" when claimed after sitting idle

**2.1.173**

June 11, 2026

* Fixed Fable 5 model names with a `[1m]` suffix not being normalized — Fable 5 includes 1M context by default, so the suffix is now stripped automatically
* Fixed a spurious "sandbox dependencies missing" startup warning on Windows when sandbox was enabled in settings

**2.1.172**

June 10, 2026

**Added**

* Added a search bar when browsing a marketplace's plugins in `/plugin`
* Added `model` attribute to the `claude_code.lines_of_code.count` OTEL metric

**Changed**

* Sub-agents can now spawn their own sub-agents (up to 5 levels deep)
* Amazon Bedrock now reads the AWS region from `~/.aws` config files when `AWS_REGION` isn't set, matching AWS SDK precedence; `/status` shows where the region came from
* Disable mouse tracking on Windows consoles that don't fully support it
* Reduced idle CPU usage: `/goal` status chip no longer re-renders the terminal at 5 Hz while idle, and fewer UI re-renders while subagents run in parallel
* `/code-review` now keeps the `ultra` option visible when you're not signed in to claude.ai, with an explanation that the cloud review requires a claude.ai account
* Shortened the Remote Control footer indicator to "/rc active" and hid it on narrow terminals
* Stopped promoting `/loop` in remote sessions, where pending loops don't keep the container alive

**Improved**

* Improved performance in long conversations by removing redundant message normalization and avoiding full message-history transforms when streaming tool-use state is unchanged
* Improved Claude in Chrome tool loading: browser tools now load in a single batched call instead of one per tool
* Improved the non-interactive Usage Policy refusal message to suggest starting a new session or changing your model

**18 bug fixes**

* Fixed sessions using 1M context without usage credits getting permanently stuck — the session now automatically compacts back under the standard context limit
* Fixed a repeating "an image in the conversation could not be processed and was removed" error when the conversation contained multiple images
* Fixed the agents view keeping a session under Working with a busy spinner for up to 30 seconds after the worker replied
* Fixed background agents potentially reading another directory's project settings (`.mcp.json` approvals, trust) when dispatched onto a pre-warmed worker
* Fixed background-session attach failing with EAUTH for sessions started on an older version after the daemon auto-updated
* Fixed a background sub-agent staying stuck as "active" in the agent panel after a nested agent it spawned was stopped
* Fixed `/model` suggestions in the `claude agents` dispatch input rendering with a misleading slash prefix and showing models disabled for your org
* Fixed `availableModels` restrictions not being applied to subagent model overrides, the agent dispatch model picker, and the advisor model
* Fixed `availableModels` allowlists hiding the `/model` picker's Opus and Sonnet 1M rows when entries use version-specific IDs like `claude-opus-4-8`
* Fixed the `/model` picker on Bedrock offering models the provider doesn't serve — selecting one silently switched the session model and lit the selection marker on multiple rows
* Fixed model IDs getting a doubled 1M-context suffix (e.g. `[1M][1m]`) when `ANTHROPIC_DEFAULT_OPUS_MODEL` already includes one
* Fixed `opusplan` model setting not shipping with 1M context in plan mode for entitled users; the `opusplan[1m]` workaround now also correctly switches to Opus in plan mode
* Fixed `WebFetch(domain:*.example.com)` wildcard domain rules never matching subdomains in allow, deny, and ask position, and file permission rules with mid-pattern wildcards (e.g. `Read(secrets-*/config.json)`) being rejected at startup
* Fixed up-arrow prompt history showing the main agent's prompts while a subagent's chat tab is open
* Fixed memory recall not finding mounted team memory stores (`CLAUDE_MEMORY_STORES`) in remote sessions
* Fixed workflow validation rejecting scripts whose prompt strings or comments merely mention `Date.now()`/`Math.random()`
* Fixed the `/plugin` marketplace list losing its cursor after backing out of a long plugin list, and Esc from the plugin browser returning to the wrong tab
* \[VSCode] Fixed PowerShell tool calls rendering as raw JSON instead of a proper command display and permission dialog, and stripped ANSI escape codes from displayed shell output

**2.1.170**

June 9, 2026

* Introducing Claude Fable 5: a Mythos-class model that we’ve made safe for general use. Fable’s capabilities exceed those of any model we’ve ever made generally available. Update to version 2.1.170 for access. [https://www.anthropic.com/news/claude-fable-5-mythos-5](https://www.anthropic.com/news/claude-fable-5-mythos-5)
* Fixed sessions not saving transcripts (and not appearing in --resume) when launched from the VS Code integrated terminal or any shell that inherited Claude Code environment variables.

**2.1.169**

June 8, 2026

**Added**

* Added `--safe-mode` flag (and `CLAUDE_CODE_SAFE_MODE`) to start Claude Code with all customizations (CLAUDE.md, plugins, skills, hooks, MCP servers) disabled for troubleshooting
* Added `/cd` command to move a session to a new working directory without breaking the prompt cache mid-session
* Added a `disableBundledSkills` setting and `CLAUDE_CODE_DISABLE_BUNDLED_SKILLS` environment variable to hide bundled skills, workflows, and built-in slash commands from the model
* Added a tip suggesting `claude agents` when running multiple concurrent sessions

**Changed**

* `/workflows` now opens immediately even while a turn is in progress
* Reduced CPU usage while responses stream and during spinner animations
* Restored a default 5-minute idle timeout on Vertex/Foundry so a stalled stream aborts instead of hanging indefinitely; set `API_FORCE_IDLE_TIMEOUT=0` to opt out
* Remote-managed settings with an invalid entry now apply their remaining valid policies and surface the validation error, instead of silently dropping the whole payload
* Background sessions now preserve `--ide`, `--chrome`, `--bare`, `--remote-control`, and other flags across retire→wake, and respawn state validation was hardened
* Background sessions are now told that shared-checkout edits are blocked until they enter a worktree, avoiding a wasted rejected edit before `EnterWorktree`
* The "CLAUDE.md is too long" warning threshold now scales with the model's context window
* Auto-updater on Windows now stops retrying within a session once `claude.exe` is held by another process
* Promo credit claims for Apple/Google-billed subscribers without a payment method now explain where to add one

**Improved**

* Improved `TaskCreate` reliability: malformed inputs are repaired automatically and validation errors for unloaded tools include the schema
* Improved the error message shown when your organization has disabled API key authentication, with guidance based on where the active API key comes from
* Improved color contrast for skill tags in the slash-command menu

**14 bug fixes**

* Fixed Up/Down arrows jumping to command history past the wrapped rows of a long input line — they now move through each visual row first, and history recall enters at the near edge
* Fixed enterprise managed MCP policies (`allowedMcpServers`/`deniedMcpServers`) not being enforced on reconnect, IDE-typed configs, `--mcp-config` servers during the first session after install, or before remote settings loaded; also fixed slow cold starts for orgs without remote settings
* Fixed a \~30-50ms UI stall at the start of each turn for macOS users logged in with claude.ai credentials
* Fixed `claude -p` being slow or appearing to hang on Windows while waiting for the slash-command/skill scan (regression in 2.1.161)
* Fixed Remote Control getting stuck on "reconnecting" after resuming a session when an OAuth token refresh happened at the same time
* Fixed Git Credential Manager's "Connect to GitHub" popup appearing on Windows at startup when background git commands ran without cached credentials
* Fixed footer hints (e.g. "esc to interrupt") not showing for users with a custom statusline
* Fixed stale permission and dialog prompts reappearing every time you reattached to a remote session whose worker had died while waiting on them
* Fixed `claude agents --json` omitting blocked and just-dispatched background sessions; added `--all` to include completed sessions, plus new `id` and `state` fields
* Fixed agents view leaving a stale/garbled frame after navigating back from an agent on WSL in Windows Terminal
* Fixed background agents ignoring project-level settings `env` values (e.g. `ANTHROPIC_MODEL`) when dispatched onto a pre-warmed worker
* Fixed MCPB plugin cache being spuriously invalidated on Windows, causing unnecessary re-extraction
* Fixed plugin `.in_use` PID lock files accumulating without bound; stale markers from crashed sessions are now swept once per day
* Fixed untrusted project settings being able to set OTEL client-certificate paths without trust confirmation

**2.1.168**

June 6, 2026

* Bug fixes and reliability improvements

**2.1.167**

June 6, 2026

* Bug fixes and reliability improvements

**2.1.166**

June 6, 2026

**Added**

* Added `fallbackModel` setting to configure up to three fallback models tried in order when the primary model is overloaded or unavailable; `--fallback-model` now also applies to interactive sessions
* Added glob pattern support in deny rule tool-name position (`"*"` denies all tools); allow rules reject non-MCP globs, and unknown tool names in deny rules warn at startup

**Changed**

* Hardened cross-session messaging: messages relayed via `SendMessage` from other Claude sessions no longer carry user authority — receivers refuse relayed permission requests, and auto mode blocks them
* `MAX_THINKING_TOKENS=0`, `--thinking disabled`, and the per-model thinking toggle now disable thinking on models that think by default via the Claude API (3P providers unchanged)
* Claude Code now retries a turn once on the fallback model when the API rejects an unexpected non-retryable error; auth, rate-limit, request-size, and transport errors still surface immediately
* `claude update` now announces the target version before downloading instead of going silent
* `claude agents`: typing a URL into the list now filters to the session whose first prompt contained it

**14 bug fixes**

* Fixed a recurring "image could not be processed" error and extra token usage when an unprocessable image was sent in a session
* Fixed remote sessions becoming permanently stuck when a brief backend disruption occurred during worker registration at startup
* Fixed flickering in JetBrains IDE terminals (IntelliJ, PyCharm, WebStorm, etc.) on 2026.1+ by enabling synchronized output
* Fixed Shift+non-ASCII characters (e.g. Shift+ä → Ä) being dropped in terminals using the Kitty keyboard protocol (WezTerm, Ghostty, kitty)
* Fixed PowerShell command validation occasionally hanging far past its time budget on Windows when a killed process's children held its output pipes
* Fixed orphaned `claude --bg-pty-host` processes spinning at 100% CPU after the daemon dies while connected on macOS
* Fixed voice mode requiring `/login` to clear a stale auth check after toggling `/voice`
* Fixed managed settings with an invalid entry silently disabling enforcement of their remaining valid policies
* Fixed managed-settings `allowedMcpServers`/`deniedMcpServers` predicates not matching when they use `${VAR}` references
* Fixed background agent sessions that entered a git worktree crash-looping with "No conversation found" when reopened from `claude agents`
* Fixed duplicated thinking text in the Ctrl+O transcript view while streaming
* Fixed `/doctor` showing a contradictory failed "Not inside a remote session" check when run inside a remote session
* Fixed the cursor sticking at the end of the first line when typing a multiline prompt in the `claude agents` dispatch and reply inputs
* Fixed blank lines appearing between background agent rows in the task list on terminals without Unicode support

**2.1.165**

June 5, 2026

* Bug fixes and reliability improvements

**2.1.163**

June 4, 2026

**Added**

* Added `requiredMinimumVersion` and `requiredMaximumVersion` managed settings — Claude Code refuses to start if its version is outside the allowed range and directs the user to an approved version
* Added `/plugin list` command to list installed plugins, with `--enabled`/`--disabled` filters
* Added a "c to copy" shortcut to `/btw` that copies the raw markdown answer to the clipboard, preserving formatting when pasted elsewhere
* Skills: added `\$` escape syntax to include a literal `$` before a digit in command bodies

**Changed**

* Hooks: Stop and SubagentStop hooks can now return `hookSpecificOutput.additionalContext` to give Claude feedback and keep the turn going without being labeled a hook error
* stdio MCP servers now receive the same `CLAUDE_CODE_SESSION_ID` as hooks/Bash on `--resume`
* Background agent sessions now update to a new Claude Code version in the background, so opening a session after an update no longer waits on a cold restart
* Clearer descriptions for built-in commands and skills in the / menu
* The subscription-switch suggestion now shows in the startup announcement slot instead of a toast
* `claude agents` dispatching from the state-grouped view now starts the session in the directory the agent view was opened from

**12 bug fixes**

* Fixed `claude -p` hanging forever after its final result when a backgrounded command never exits — background shells are now stopped \~5s after the result once stdin closes
* Fixed `claude -p` failing with "ANTHROPIC_API_KEY required" on Bedrock/Vertex/Foundry when `CI=true` and no Anthropic API key is set
* Fixed bash commands failing under bazel and EDR-protected Go workflows: `$TMPDIR` was overridden to `/tmp/claude-{uid}` for all commands instead of only sandboxed ones (regression in 2.1.154)
* Fixed Bash commands failing on Windows with "EEXIST: file already exists" on the session-env directory when it has the read-only attribute or is inside OneDrive
* Fixed org-managed permission rules not applying for the entire session when the managed settings fetch completed during startup on a fresh config directory
* Fixed background sessions in `claude agents` losing their running background tasks when reattached after a Claude Code update
* Fixed terminal misalignment and a multi-second hang when exiting the agent view by pressing Esc
* Fixed clicking Stop on a background-task chip in the desktop app not clearing the chip when the underlying process was already gone
* Fixed keyboard input becoming permanently unresponsive after a paste operation whose end marker is dropped by the terminal
* Fixed hook `if: "Bash(...)"` conditions firing on every Bash command containing `$()` or `$VAR`; the pattern now matches against commands inside subshells and backticks too
* Fixed deny rules on home-directory paths (e.g. `Read(~/Desktop/**)`) not blocking Bash commands that reference the path via `$HOME`
* Fixed a stray "(no content)" line left in the transcript after closing panel dialogs like /mcp and /plugins

**2.1.162**

June 3, 2026

**Changed**

* `claude agents --json` now includes `waitingFor` showing what a waiting session is blocked on (e.g. permission prompt)
* `--tools`: explicitly listing Grep/Glob now provides the dedicated search tools on native builds with embedded search (previously these names were silently ignored)
* `/effort` now confirms when your chosen level will persist as the default for new sessions
* Clicking a slash command in the autocomplete menu now fills it into your prompt instead of running it immediately; press Enter to run
* Remote Control now shows as a persistent footer pill (with a link to the session) instead of a startup message
* Renamed Windsurf to Devin Desktop in the `/ide` menu, `/terminal-setup`, and `/scroll-speed`, following the editor's rebrand
* Quieter startup: notices group by severity, and session info and announcements share a single line per launch
* Startup warnings rewritten to be shorter and clearer, each with a concrete fix
* Launch-prompt warnings (deep link/pre-filled prompt) now stay pinned below the input until you act instead of scrolling away
* Failed turns now show a compact warning line instead of a multi-line red error block
* Background dispatch spawn failures now report the error class name when no errno is available
* Removed the "Claude in Chrome enabled" and "marketplace installed" startup messages; model auto-updates and the team-onboarding tip now show as quiet notices under the logo

**Improved**

* Improved background service startup and `claude update` verification to wait out endpoint-security scanning of new binaries instead of failing after 5 seconds

**15 bug fixes**

* Fixed a silent startup hang when the config directory is read-only or unwritable — Claude Code now starts with in-memory config and surfaces startup errors instead of showing a blank screen
* Fixed WebFetch permission rules not being applied to built-in preapproved domains; explicit `WebFetch(domain:...)` deny/ask/allow rules now take precedence over the preapproved-host auto-allow
* Fixed Windows permission rules never matching when spelled with backslashes (`~\`, `\\server\share`) or case-variant paths, and Read deny rules not hiding files from Glob/Grep results
* Fixed an interrupt (Esc) sent at the very start of a turn being silently dropped in stream-json/SDK sessions, leaving the turn running with no "Interrupted" feedback
* Fixed API 400 `no low surrogate in string` errors for classifier side-queries and MCP server descriptions containing emoji near a truncation boundary
* Fixed MCP per-server `timeout` config values below 1000 ms being floored to a 1-second watchdog that aborted every tool call; sub-1000 ms values are now ignored (falling back to `MCP_TOOL_TIMEOUT` or default), and `claude mcp get` annotates them accordingly
* Fixed the LSP tool's `workspaceSymbol` operation returning no results; it now accepts a `query` parameter and passes it to the language server
* Fixed `claude agents` cutting live status text (tool args, replies, prompts, exec output) at 60–120 columns on wide terminals; the status detail now uses the full terminal width
* Fixed `claude agents` truncating long session names at 40 columns; the name column now grows with terminal width
* Fixed `claude agents` attach occasionally bouncing straight back to the session list on the first try after a background-service restart
* Fixed `claude agents` Ctrl+V image paste doing nothing in the dispatch input and the session reply box; pasting with no image now shows a hint
* Fixed backgrounding a session with ← silently losing the conversation when the background service cannot start; the session stays in the list as a failed row you can wake with Enter
* Fixed replies from the agents view that fail to send being lost; they are now queued for delivery on the next session start
* Fixed cross-session messaging (`SendMessage`) silently breaking when `CLAUDE_CODE_TMPDIR` or `$TMPDIR` points at a deep directory
* Fixed opening a running background session from `claude agents` stalling for 5 seconds before attaching

**2.1.161**

June 2, 2026

**Added**

* \[VSCode] Added a tip suggesting disabling terminal GPU acceleration (or running `/terminal-setup`) to fix garbled glyphs

**Changed**

* `OTEL_RESOURCE_ATTRIBUTES` values are now included as labels on metric datapoints, so you can slice usage metrics by custom dimensions like team or repo
* `claude agents` rows now show `done/total` before the detail when work is fanned out; peek shows the longest-running item
* `/mcp` now collapses claude.ai connectors you've never signed in to behind a "Show unused connectors" row
* Parallel tool calls: a failed Bash command no longer cancels other calls in the same batch — each tool returns its own result independently
* Fullscreen mode: clipboard now uses `wl-copy`/`xclip`/`xsel` on Linux when available, copies to both the clipboard and PRIMARY selection for middle-click paste, and the "hold `{key}` for native selection" hint now shows the correct key per terminal

**Improved**

* Improved terminal rendering performance by stabilizing the layout engine's JIT compilation profile
* Improved rendering performance for large file writes

**14 bug fixes**

* Fixed the `/effort` dialog, workflow animations, and prompt keyword shimmer not honoring the "Reduce motion" setting
* Fixed `forceLoginOrgUUID`/`forceLoginMethod` managed-settings policies blocking third-party provider sessions (Bedrock, Vertex, Foundry, Mantle) alongside the org pin (regression in 2.1.146)
* Fixed background subagent output corrupting `claude -p` stdout when using `--output-format text` or `json`
* Fixed `/usage-credits` starting a re-login for Team and Enterprise admins instead of pointing to the organization's usage settings page
* Fixed `/autofix-pr` reporting "cannot run on the default branch" when the session is inside a git worktree or another repository
* Fixed `--resume` picker not showing sessions from the current directory when it isn't a git worktree (e.g., jj workspaces)
* Fixed Windows hooks that invoke bash explicitly (e.g., `/usr/bin/bash script.sh`) failing with "command not found" or "cannot execute binary file"
* Fixed OpenTelemetry log events (`user_prompt`, `api_request`, `tool_result`, `tool_decision`) being silently dropped when emitted before telemetry initialization completed
* Fixed `claude mcp` list/get/add printing secrets to the terminal: `${VAR}` references are no longer expanded, and credential headers and URL secrets are redacted
* Fixed Workflow agents spawned with `isolation: "worktree"` in background sessions being blocked from editing files inside their own worktree
* Fixed background sessions dispatched from `claude agents` booting on a stale model from the daemon's environment instead of the model in `settings.json`
* Fixed a potential crash when rendering Write tool results after resuming a session
* Fixed completed subagents getting stuck showing as running when an error occurs while finalizing their result
* Fixed `EADDRINUSE` errors from tools that bind Unix sockets under `$TMPDIR` when `CLAUDE_CODE_TMPDIR` is set to a deep path

**2.1.160**

June 2, 2026

**Added**

* Added a prompt before writing to shell startup files (`.zshenv`, `.zlogin`, `.bash_login`) and `~/.config/git/`, which could otherwise lead to unintended command execution

**Changed**

* `acceptEdits` mode now prompts before writing build-tool config files that grant code execution (`.npmrc`, `.yarnrc*`, `bunfig.toml`, `.bazelrc`, `.pre-commit-config.yaml`, `.devcontainer/`, etc.)
* Edit no longer requires a separate Read after viewing a file with `grep`: single-file `grep`/`egrep`/`fgrep` commands now satisfy the read-before-edit check
* Removed `CLAUDE_CODE_OPUS_4_6_FAST_MODE_OVERRIDE`; the environment variable is now a no-op
* Removed the JetBrains plugin install suggestion from startup
* Renamed the dynamic-workflow trigger keyword from `workflow` to `ultracode`. The word "workflow" no longer triggers a run; asking for one in your own words still works. The trigger keyword is highlighted in violet in the prompt input

**Improved**

* Improved performance of opening recently-inactive background agent sessions in `claude agents`
* Improved auto mode classifier latency by reducing reasoning on routine actions, lowering the chance of "could not evaluate this action" blocks
* Improved background-session teardown (`claude rm`/`stop`, idle reap) to send SIGTERM to running shell subprocesses before SIGKILL, so cleanup handlers run

**18 bug fixes**

* Fixed copy-on-select not writing to the Windows clipboard on WSL — now uses PowerShell interop instead of OSC 52, which terminals like MobaXterm don't support
* Fixed restoring a completed session from `claude agents` dropping chat history and re-running the original prompt
* Fixed background sessions re-attached after overnight retire losing their conversation and re-running the original prompt
* Fixed `claude --bg` occasionally failing with "socket missing" when the background daemon was cold-starting on a loaded machine
* Fixed an issue on Windows where the directory a background session was started in could not be deleted after `claude rm` until the background daemon exited
* Fixed background agents that resumed work being shown under Completed in the agents list
* Fixed `claude agents` freezing for several seconds when returning to the session list due to the auto-updater re-checking on every exit
* Fixed Esc, arrow keys, and typing becoming unresponsive on Windows when attached to a background session or in the agent view while the host is under heavy CPU load
* Fixed background agents emitting terminal sync-output markers to terminals that don't support them (Apple Terminal, tmux), causing render artifacts when entering a running agent
* Fixed mouse wheel scrolling prompt history instead of the transcript right after opening a session from the agents list
* Fixed CJK IME composition appearing at the bottom-left of the screen instead of at the input caret in the `claude agents` view
* Fixed valid `file:///C:/...` links being rewritten to a broken path on Windows terminals with hyperlink support
* Fixed voice mode failing to connect when the project directory or branch name contains non-ASCII or special characters
* Fixed the auto mode unavailability message on third-party providers (Bedrock/Vertex/Foundry) to point to the `CLAUDE_CODE_ENABLE_AUTO_MODE` opt-in instead of incorrectly blaming the model
* Fixed `/effort ultracode` incorrectly blaming the dynamic workflows setting when the model cannot run xhigh; ultracode is no longer offered on models that do not support it
* Fixed model-not-found errors suggesting `--model` when running via the SDK or other hosts where the CLI flag doesn't apply
* Fixed Claude's past replies disappearing from scrollback when resuming a brief mode session with brief mode turned off
* Fixed vim mode `p` pasting on the line below instead of at the cursor when the register was yanked with `v$`

**2.1.159**

May 31, 2026

* Internal infrastructure improvements (no user-facing changes)

**2.1.158**

May 30, 2026

* Auto mode is now available on Bedrock, Vertex, and Foundry for Opus 4.7 and Opus 4.8. Opt in by setting `CLAUDE_CODE_ENABLE_AUTO_MODE=1`

**2.1.157**

May 29, 2026

**Added**

* Added `claude plugin init <name>` to scaffold a new plugin in `.claude/skills`
* Added autocomplete for `/plugin` arguments: subcommands, installed plugin names, and plugins from known marketplaces
* Added a "Workflow keyword trigger" setting in /config to stop the word "workflow" in a prompt from triggering a dynamic workflow

**Changed**

* Plugins in `.claude/skills` directories are now automatically loaded, no marketplace required
* `claude agents`: the `agent` field in `settings.json` is now honored for dispatched sessions, with `--agent <name>` to override it
* `EnterWorktree` can now switch between Claude-managed worktrees mid-session
* `tool_decision` telemetry events now include `tool_parameters` (bash commands, MCP/skill names) when `OTEL_LOG_TOOL_DETAILS=1`
* Worktrees managed by Claude are now left unlocked when the agent finishes, so `git worktree remove`/`prune` can clean them up
* `/terminal-setup` now disables GPU acceleration in VS Code/Cursor/Windsurf integrated terminals to prevent garbled-text rendering
* The Feature of the Week credit-claim status now appears as a notification in the status area instead of a line above the prompt
* `claude agents`: slash-command autocomplete in the dispatch input now matches substrings
* Removed the "bash commands will be sandboxed" startup banner — sandbox status still shows in `/status` and when a command is blocked
* Removed the "/ide for …" startup hint toast
* Pressing backspace right after a workflow trigger keyword now dismisses the workflow request (same as alt+w) instead of deleting a character

**Improved**

* Improved performance of long and resumed conversations by eliminating redundant message-rendering recomputations

**18 bug fixes**

* Fixed unprocessable images (zero-byte, corrupt) attached via paste, MCP, or dialog crashing the request instead of becoming a text placeholder
* Fixed sandbox network permission prompts appearing in auto and bypass-permissions mode when using the desktop app, IDE extensions, or SDK
* Fixed `claude agents` completed sessions not retiring when an idle subagent was still parked or had leaked a backgrounded shell
* Fixed `claude agents` pressing Esc not cancelling a slow "opening…", leaving the list unresponsive
* Fixed background agent worktrees under `.claude/worktrees/` being orphaned after the 30-day job retention sweep
* Fixed background sessions re-attached after a sleep/wake not telling the model the correct date
* Fixed copy-on-select in `claude agents` not reaching the system clipboard inside tmux with `set-clipboard on` (regression in 2.1.153)
* Fixed `--resume` not reporting background subagents that were running when the previous Claude Code process exited
* Fixed the `--resume` session picker leaving its contents on the terminal after exiting in fullscreen mode
* Fixed `--worktree` and `--worktree --tmux` returning to the canonical repo root instead of the current linked worktree
* Fixed the `/model` picker showing an incorrect "Newer version available" hint when the selected model is already the newest in its family; the pinned-model row now shows the model's description instead of its raw ID
* Fixed literal markdown markers (backticks, asterisks) appearing in the in-progress message text in fullscreen mode
* Fixed the terminal freezing after approving the managed-settings security dialog at startup
* Fixed a rare duplicate line appearing in scrollback after the terminal UI redraws
* Fixed right-click paste duplicating the clipboard in the VS Code, Cursor, and Windsurf integrated terminals
* WSL: fixed image paste (`alt+v` keybinding), screenshot paste on Windows 11, and added support for dragging images from Windows Explorer
* \[IDE] Fixed clicking Stop while a background subagent is running not actually stopping it
* \[VSCode] Fixed the fast mode indicator not appearing on Opus 4.8

**2.1.156**

May 29, 2026

* Fixed an issue when using Opus 4.8 where thinking blocks were modified, leading to API errors.

**2.1.154**

May 28, 2026

**Added**

* Introducing dynamic workflows: ask Claude to create a workflow and it orchestrates work across tens to hundreds of agents in the background, so you can take on larger, more complex tasks. Run `/workflows` to view your runs
* Added Claude Opus 4.8 support and 4.7 → 4.8 migration guidance to the `/claude-api` skill

**Changed**

* Opus 4.8 is here! Now defaults to high effort · /effort xhigh for your hardest tasks
* Fast mode on Opus 4.8 is now available at a fraction of its previous cost: 2x the standard rate for 2.5x the speed
* The lean system prompt is now the default for all models except Haiku, Sonnet, and Opus 4.7 and earlier
* Claude now reserves the multiple-choice question prompt for decisions it genuinely cannot make itself, instead of asking when it already has enough context to proceed
* `/simplify` now runs a cleanup-only review (reuse, simplification, efficiency, altitude) and applies the fixes, instead of running the full `/code-review --fix` bug-hunting review
* Renamed the `/effort` slider labels from "Speed"/"Intelligence" to "Faster"/"Smarter" for clarity
* `claude agents`: type `! <command>` to run a shell command as a background session you can attach to and detach from. Also available as `claude --bg --exec '<command>'`
* `claude agents`: `/logout` now signs you out instead of being sent to a background session
* `←←` to open the agents view now works on Bedrock, Vertex, Foundry, and with telemetry disabled
* Claude in Chrome: pick which connected browser to use via `/chrome` → "Select browser…", or in-chat when a browser action runs with multiple connected
* Plugins can now declare `defaultEnabled: false` in `plugin.json` or a marketplace entry; enable them with `/plugin` or `claude plugin enable`. Dependencies of enabled plugins are still enabled automatically
* The `/plugin` Discover tab now pins plugins whose relevance signals match the current directory with a "suggested for this directory" annotation
* Streaming tool execution is now always enabled, including when telemetry is disabled or on Bedrock/Vertex/Foundry (previously behind a feature flag)
* Stdio MCP server subprocesses now receive `CLAUDE_CODE_SESSION_ID` and `CLAUDECODE=1` in their environment
* `claude mcp list`/`get` now show unapproved `.mcp.json` servers as `⏸ Pending approval` instead of auto-approving and connecting when output is piped
* `/remote-control` autocomplete now shows "Disconnect Remote Control" when Remote Control is already active
* Deprecated `CLAUDE_CODE_OPUS_4_6_FAST_MODE_OVERRIDE` (will be removed on 06/01). To use fast mode on Opus 4.6, switch with `/model claude-opus-4-6[1m]` and then `/fast on`
* Removed the stale "& for background" hint from the shortcuts help panel
* \[VSCode] Auto mode no longer requires the bypass-permissions setting to appear in the mode picker, and a dismissable notice on the new-session screen explains auto mode the first time it's active

**Improved**

* Improved the auto-mode classifier's detection of data exfiltration, particularly bulk transfers of repository contents

**22 bug fixes**

* Fixed `rm -rf $HOME` not being blocked as a dangerous path when `HOME` has a trailing slash
* Fixed `$TMPDIR` resolving to different directories in sandboxed vs unsandboxed Bash commands within the same session
* Fixed unreadable highlighted-row text in `claude agents` when the Claude Code theme doesn't match the terminal background
* Fixed background-agent completion notifications triggering premature "out of context" behavior on some 1M-context models
* Fixed background-session classifier losing the user's goal when a scheduled `/command` fires
* Fixed pinned background sessions respawning every minute after a Claude Code update, causing repeated agent-start notifications and process churn at idle
* Fixed background sessions stuck at "blocked", "running", or "working" not retiring after the idle grace period
* Fixed subagents in background sessions bypassing the worktree-isolation guard and writing to the shared checkout
* Fixed orphaned `claude --bg-pty-host` processes spinning at 100% CPU after the daemon exits on macOS
* Fixed number key shortcuts not working for options shown below the divider in option dialogs
* Fixed `worktree.baseRef: "head"` resolving to the main checkout's HEAD instead of the current worktree's HEAD when spawning subagents or calling `EnterWorktree` from inside a linked worktree
* Fixed a stray leading space on wrapped lines when the previous line ended exactly at the terminal width
* Fixed intermittent terminal rendering corruption in VS Code by capping the number of distinct colors the thinking spinner produces
* Fixed plan file names including `[Image #N]` / `[Pasted text #N]` placeholders when a plan-mode prompt starts with pasted images or text
* Fixed a phantom expand/click affordance on colored tool output: short ANSI-colored lines that fit on screen no longer show a "ctrl+o to expand" hint
* Fixed a single invalid `allowedMcpServers`/`deniedMcpServers` entry in managed settings discarding all managed-settings policy; the bad entry is now dropped with a `claude doctor` warning
* Fixed API 400 errors on models that don't support the effort parameter when `CLAUDE_CODE_ALWAYS_ENABLE_EFFORT` is set
* Windows: Fixed update failures caused by `claude.exe` being in use showing a generic error instead of telling you to close other sessions and retry
* Fixed the task panel below the prompt showing a stray unselectable "main" row when only a workflow is running
* Fixed /mcp tools list and tool detail rendering when MCP servers have long or multi-line tool names or long descriptions
* Fixed the /model picker not showing fast mode pricing on the Default option for API (pay-as-you-go) users when fast mode is on
* Fixed auto mode incorrectly blocking actions with "could not evaluate this action" when the safety classifier ran out of output tokens while reasoning

**2.1.153**

May 28, 2026

**Added**

* Added `skipLfs` option to `github`/`git` plugin marketplace sources to skip Git LFS downloads during clone and update

**Changed**

* Claude Code now shows a one-time notice when your npm global install can't auto-update; `/doctor` lists the fixes
* Status line commands now receive `COLUMNS` and `LINES` environment variables so scripts can size output to the terminal width
* `claude agents`: autocomplete in the dispatch input now suggests native slash commands and bundled skills, not just project skills
* `claude agents`: PR column now shows `PR #N` for a single PR or `N PRs` for multiple
* `claude doctor` now shows the result of your last update attempt
* Combined the separate "needs authentication" startup notifications for MCP servers and connectors into a single message
* macOS: background agents now appear as "Claude Code" in Privacy & Security and keep their permission grants across upgrades
* `--strict-mcp-config` no longer strips inline `mcpServers` from explicitly-passed agent definitions (`--agents` / SDK `agents`), and blocked subagent MCP servers now surface a visible warning
* `/bg` while Claude is responding now continues the response in the background session instead of dropping it
* `/model` now saves your selection as the default for new sessions (matching the IDE). Press `s` in the picker to switch models for the current session only.
* If you customized the `modelPicker:setAsDefault` keybinding, rename it to `modelPicker:thisSessionOnly` in keybindings.json (the `d` action was replaced by `s`)

**24 bug fixes**

* Fixed stateful MCP servers without the optional GET SSE stream reconnect-looping on `tools/list` (regression in v2.1.147)
* Fixed a regression where a custom API gateway could receive the user's Anthropic OAuth credential instead of the gateway's own token
* Fixed subagent (Agent tool) frontmatter MCP servers ignoring `--strict-mcp-config`, `--bare`, remote mode, enterprise managed MCP config, and managed-settings MCP server allow/deny policies
* Fixed the Windows PowerShell installer reporting "Installation complete!" when installation actually failed
* Fixed `claude update` installing the latest version instead of the configured release channel's version for npm installations
* Fixed excessive memory usage (multiple GB) when resuming a session by transcript file path on machines with many stored sessions
* Fixed `claude agents` and `claude --bg` running on a stale daemon started before binary-takeover support, even after upgrading
* Fixed a hang where the CLI could fail to exit when stdin was closed without EOF in stream-json mode, leaving a stale session marker behind
* Fixed malformed `file://` links in Claude's responses not being clickable in the terminal
* Fixed `claude --help` rendering unwrapped output on terminals narrower than 92 columns
* Fixed MCP tool progress notifications not rendering in the collapsed tool view
* Fixed `Agent` tool with `subagent_type: 'claude'` running in an undocumented temporary worktree, which could silently discard outputs written to gitignored paths
* Fixed `/btw` keyboard shortcuts becoming unresponsive in background sessions while a task is running
* Fixed background sessions writing temp files to `$CLAUDE_JOB_DIR` triggering a "sensitive file" permission prompt
* Fixed recovering a background agent whose working directory was deleted showing a truncated stack trace instead of a clear error message
* Fixed `EnterWorktree` not being available immediately in background sessions (previously required `ToolSearch` first)
* Fixed `cmd+k` in iTerm2/Terminal.app not repainting attached background sessions
* Fixed the IME candidate window appearing at the bottom of the screen instead of next to the input caret in attached background sessions on Windows
* Fixed background-color bleed when attaching to a background agent from 256-color-only terminals after the agent had rendered file diffs
* Fixed `/copy` and copy-on-select silently failing to update the system clipboard when attached to a background session inside tmux
* Fixed opening `claude agents` with Remote Control enabled leaving zombie session entries on the Code tab after exiting
* Fixed `/rename` in background sessions not updating the session banner immediately
* Fixed Windows update rollback: if a Windows update fails, Claude Code now restores the original executable by copy and tells you how to recover
* \[VSCode] Fixed Claude Code processes not shutting down cleanly when VS Code closed on Windows, causing false "unclean exit" reports and orphaned MCP servers

**2.1.152**

May 27, 2026

**Added**

* Added `/reload-skills` command to re-scan skill directories without restarting the session
* Added a `MessageDisplay` hook event that lets hooks transform or hide assistant message text as it is displayed
* Added `pluginSuggestionMarketplaces` managed setting: admins can allowlist org marketplaces whose plugins may be suggested via context-aware tips
* Added the session entrypoint as an OpenTelemetry metric attribute (`app.entrypoint`, opt-in via `OTEL_METRICS_INCLUDE_ENTRYPOINT=true`)

**Changed**

* `/code-review --fix` now applies review findings to your working tree after the review, surfacing reuse, simplification, and efficiency suggestions; `/simplify` now invokes `/code-review --fix`
* Skills and slash commands can now set `disallowed-tools` in frontmatter to remove tools from the model while the skill is active
* `SessionStart` hooks can now return `reloadSkills: true` to re-scan skill directories, making skills installed by the hook available in the same session
* `SessionStart` hooks can now set the session title via `hookSpecificOutput.sessionTitle` on startup and resume
* `claude plugin marketplace remove` now accepts `--scope user|project|local` for symmetry with `marketplace add`, `install`, and `uninstall`
* Claude Code now switches to your configured `--fallback-model` for the rest of the session when the primary model is not found, instead of failing every request
* Auto mode no longer requires opt-in consent
* Vim mode: `/` in NORMAL mode now opens reverse history search (like Ctrl+R), matching bash/zsh vi-mode
* The `/usage` breakdown now includes large session files; files are scanned with a streaming read so memory usage stays flat
* Thinking summaries in the collapsed group now stay readable for at least 3 seconds, render as markdown, and cap at 10 lines (`Ctrl+O` shows the full thinking)
* In fullscreen mode, the "Thinking for Ns" indicator now counts up live while the model is thinking, and keeps its value if you interrupt mid-thought
* Simplified the Workflow tool's inline progress display — live agent counts now show only in the persistent workflow status row below the prompt
* The post-response timer now shows "Waiting for N background agents/workflows to finish" when backgrounded agents or workflows are still running, and reports the cumulative time once their results are processed

**16 bug fixes**

* Fixed terminal styling degrading in very long sessions by recycling the renderer's style pool
* Fixed the sandbox-enabled warning not appearing in condensed startup mode — it now shows in every layout
* Fixed the loading spinner showing "still thinking"/"almost done thinking" while a tool is running, and reset the thinking status to "thinking" after each tool
* Fixed focus mode showing a spurious "N messages hidden" count on turns with no hidden activity
* Fixed clicking a link inside an expanded tool result collapsing the section instead of opening the link
* Fixed markdown table cell borders inheriting the color of inline code, wrapped continuation lines losing their style, and empty header cells showing a label in the narrow-terminal stacked layout
* Fixed plugin MCP servers with the same command but different environment variables being incorrectly deduplicated
* Fixed `/doctor` reporting "marketplace not found" or "plugin not found" for stale `enabledPlugins` entries referencing removed marketplaces or dropped plugins
* Fixed plugins that track a git branch silently no longer receiving updates after the plugin registry was rebuilt
* Fixed remote MCP servers failing to connect in Claude Code Remote sessions when the egress proxy is enabled
* Fixed the effort-change confirmation dialog appearing when the conversation has no messages or when switching between effort levels that resolve to the same underlying value
* Fixed the Agent tool description referencing an agent list that is never delivered when running with `--bare` or with attachments disabled
* Fixed a background worker crash in `claude agents` when accepting a stale permission prompt after a subagent was cancelled
* Fixed `cache_creation_input_tokens` reporting as 0 in transcript and result usage when the API reports cache writes only via the nested `cache_creation` breakdown
* Fixed the PushNotification tool incorrectly reporting "Mobile push not sent (Remote Control inactive)" in SDK-hosted sessions when Remote Control is enabled
* Fixed sessions getting stuck after a model or login switch left stale thinking-block signatures in history; now stripped proactively with a retry safety-net

**2.1.150**

May 23, 2026

* Internal infrastructure improvements (no user-facing changes)

**2.1.149**

May 22, 2026

**Added**

* Enterprise: added the `allowAllClaudeAiMcps` managed setting to load claude.ai cloud MCP connectors alongside `managed-mcp.json`

**Changed**

* `/usage` now shows a per-category breakdown of what's driving your limits usage — skills, subagents, plugins, and per-MCP-server cost
* `/diff` detail view can now be scrolled with the keyboard (arrows, `j`/`k`, `PgUp`/`PgDn`, `Space`, `Home`/`End`)
* Markdown output now renders GFM task list checkboxes (`- [ ] todo` / `- [x] done`) instead of plain bullets

**Improved**

* Improved `/feedback` reports to include the conversation that happened before context compaction, making issues from earlier in long sessions easier to triage

**21 bug fixes**

* Fixed a PowerShell permission bypass: built-in `cd` functions (`cd..`, `cd\`, `cd~`, `X:`) changed the working directory undetected, letting a later command read outside the workspace
* Fixed the sandbox write allowlist in git worktrees covering the entire main repository root instead of only the shared `.git` directory (with `hooks/` and `config` denied)
* Fixed PowerShell prefix/wildcard allow rules (e.g. `PowerShell(dotnet.exe build *)`) not pre-approving native executables and scripts
* Fixed a permission-analysis gap where the parser trusted stale variable-tracking values for `PWD`/`OLDPWD`/`DIRSTACK` across `cd`/`pushd`/`popd`
* Fixed `find` in the Bash tool exhausting the macOS system file/vnode table and crashing the host on large directory trees
* Fixed the managed-settings approval dialog leaving the terminal frozen after accepting at startup
* Fixed `/ultraplan` and remote session creation failing with "Could not capture uncommitted changes" when the working tree has no real changes
* Fixed `otelHeadersHelper` failing silently when the script path contains spaces; helper failures are now reported in `/doctor` and the debug log
* Fixed the thinking spinner staying amber across tool calls and onto fresh thinking bursts
* Fixed collapsed Bash output reporting the wrong hidden-line count for outputs with many short lines
* Fixed slash-command argument-hint clipping trailing typed characters when the hint overflows the input box
* Fixed argument-hint and progressive arg suggestions not appearing after Tab-completing a skill whose frontmatter `name:` differs from its directory basename
* Fixed the status bar showing the user's baseline `/effort` setting instead of the effort level applied by skill/agent `effort:` frontmatter
* Fixed Ctrl+O transcript view freezing at the moment it was opened instead of tailing new messages
* Fixed editing a recalled prompt-history entry losing the edit when navigating further up/down with arrow keys
* Fixed `/config` exit summary reporting phantom changes to auto-compact and theme when toggling unrelated settings
* Fixed `/insights` crashing when cached session-meta files are missing optional fields
* Fixed malformed PowerShell and History tool calls with missing input being misclassified as reads in transcript collapsing
* Fixed renaming a Remote Control session from claude.ai or the Claude mobile app not updating the local session name for `claude --resume`
* Fixed a race where a just-submitted prompt could appear twice in the up-arrow history
* Fixed tapping the "Jump to bottom" pill in fullscreen mode not dismissing it immediately

**2.1.148**

May 22, 2026

* Fixed the Bash tool returning exit code 127 on every command for some users (a regression introduced in 2.1.147)

**2.1.147**

May 21, 2026

**Changed**

* Pinned background sessions (`Ctrl+T` in `claude agents`) now stay alive when idle, are restarted in place to apply Claude Code updates, and are shed under memory pressure only after non-pinned sessions
* Renamed `/simplify` to `/code-review`. It now reports correctness bugs at a chosen effort level (e.g., `/code-review high`); pass `--comment` to post findings as inline GitHub PR comments. The old cleanup-and-fix behavior has been removed
* Prompt history no longer records consecutive duplicate entries — recalling a prompt with arrow-up and submitting it again won't add another copy

**Improved**

* Improved auto-updater: retries transient network failures, reports specific error categories and OS error codes on failure, and shows the current version when an update fails
* Improved diff rendering performance for large file edits

**28 bug fixes**

* Fixed enterprise login restrictions (`forceLoginOrgUUID` and `forceLoginMethod` managed-settings) not being enforced against third-party-provider and API-key sessions
* Fixed `&` in `!` command output displaying as `&amp;`, which broke copy-pasting URLs from commands like `gcloud auth login` on headless machines
* Fixed unknown slash commands silently doing nothing in headless/SDK mode — they now show an error message
* Fixed `/help` rendering a broken tab header and showing only one command per page on small terminals when not in fullscreen mode
* Fixed shell snapshot dropping user functions whose names start with a single underscore, which broke aliases referencing them
* Fixed plugin agents that declare multiple `Agent(...)` types in `tools:` frontmatter dropping all but the last entry
* Fixed hook `if` conditions like `PowerShell(git push*)` never matching — only `PowerShell(*)` worked
* Fixed PowerShell tool dropping output for commands that rely on the default formatter
* Fixed: on Windows, "Yes, and don't ask again" for a PowerShell script invocation now writes a rule that actually matches on subsequent runs
* Fixed PowerShell tool failing on Windows with exit code 1 when `pwsh` is installed via winget or the Microsoft Store
* Fixed `/effort` opening with the slider on the wrong level — it now starts at your current effort
* Fixed paginating MCP servers dropping resources, templates, and prompts past page 1
* Fixed full-screen strobing in attached background sessions on Windows Terminal while Claude is streaming
* Fixed: on Windows, removing a background-job worktree no longer follows NTFS junctions into the main repo
* Fixed `/background` refusing sessions whose only typed input was a skill or custom slash command
* Fixed auto mode suppressing `AskUserQuestion` when the user or a skill explicitly relies on it; the auto-mode classifier now sees the user's answers as intent signal
* Fixed `/theme` "New custom theme" and color editor dialogs not responding to Esc
* Fixed an uncaught exception at the end of streaming sessions when running via the Agent SDK
* Fixed a rare hang when waiting for scroll to settle on Windows
* Fixed stale and doubled rows in the agent view list on Windows when background session results contain wide (CJK) characters
* Fixed pasted text being delivered to agents as an unreadable `[Pasted text #N]` placeholder instead of the actual content
* Fixed plugin component counts in `claude plugin details` and `/plugin` being doubled when a plugin's manifest listed paths overlapping its default directories
* Fixed backgrounded sessions re-prompting for tool permissions you already granted with "don't ask again"
* Fixed GNOME Terminal right-click and middle-click paste not inserting text
* Fixed `CLAUDE_CODE_SUBAGENT_MODEL` not applying to teammate processes spawned by agent teams
* Fixed slash commands followed by a tab or newline being treated as an unknown command
* Fixed several spacing and layout glitches in the `/plugin`, `/status`, `/mobile`, `/sandbox`, and `/permissions` menus
* Fixed stripped images prompting the model to repeatedly re-read media that was no longer present

**2.1.145**

May 19, 2026

**Added**

* Added `claude agents --json` to list live Claude sessions as JSON for scripting (tmux-resurrect, status bars, session pickers)
* Added `agent_id` and `parent_agent_id` attributes to `claude_code.tool` OTEL spans, and fixed trace parenting so background subagent spans nest under the dispatching Agent tool span

**Changed**

* Status line JSON input now includes GitHub repo and PR information when detected
* `/plugin` Discover and Browse screens now show a plugin's commands, agents, skills, hooks, and MCP/LSP servers before installation
* `claude agents` terminal tab title now shows the awaiting-input count so an alt-tabbed window tells you when an agent needs attention
* Slash command and @-mention suggestion list now supports mouse hover and click in fullscreen mode
* Stop and SubagentStop hook input now includes `background_tasks` and `session_crons` fields

**Improved**

* Improved the Read tool to return a truncated first page with a "PARTIAL view" notice instead of a hard error when a whole-file read exceeds the token limit

**12 bug fixes**

* Fixed a permission-prompt bypass where bare variable assignments to non-allowlisted environment variables in Bash commands were auto-approved
* Fixed MCP prompt slash commands showing raw server validation errors when a required argument is omitted — the error now names the missing argument and shows expected usage
* Fixed the spinner and elapsed-time display freezing until a keypress after the terminal was resized or refocused
* Fixed the cross-project resume hint failing in default Windows PowerShell 5.1 — Windows now uses `;` as the command separator
* Fixed voice push-to-talk not working in the agent view's reply pane
* Fixed task lists rendering in random order when several tasks are created at once
* Fixed stale "Failed to install Anthropic marketplace" banner showing when the marketplace is already installed
* Fixed the PR badge in the footer not updating immediately after `gh pr create` and other PR-state-changing commands run in-session
* Fixed Agent Teams teammates with non-ASCII names failing every API call due to invalid header encoding
* Fixed `/review` using a deprecated `projectCards` GraphQL query that errored on repos with Classic Projects
* Fixed `claude plugin validate` not flagging `skills:` entries that point at a file instead of a directory — the error now suggests the parent directory
* Fixed an infinite loop where a skill using `context: fork` could repeatedly re-invoke itself instead of running

**2.1.144**

May 19, 2026

**Added**

* Added `/resume` support for background sessions — sessions started via `claude --bg` or agent view now appear alongside interactive ones, marked with `bg`
* Added elapsed duration to background subagent completion notifications (e.g. "Agent completed · 3h 2m 5s")

**Changed**

* The `/plugin` browse and discover panes now show when a plugin was last updated
* `/model` now changes the model for the current session only; press `d` in the model picker to set a default for new sessions
* Renamed "extra usage" to "usage credits" across CLI copy; `/extra-usage` is now `/usage-credits` (old name still works)
* Reduced terminal rendering glitches in VS Code by reducing spinner animation color count
* Fewer spurious tool errors during search: `head`/`tail` file views now satisfy the read-before-edit check, and a "no matches" result (exit code 1) from `egrep`, `fgrep`, `git grep`, or `git diff` is no longer reported as a command failure
* Resumed sessions now keep the model they were using instead of picking up another session's `/model` choice
* `/bg` and `←`-detach now preserve directories added via `/add-dir`
* `claude agents` / `--bg` rejection messages now name the specific gate (non-TTY, env var, or setting) instead of a generic message
* `claude --bg --name <label>` now echoes the name in the post-spawn confirmation
* `claude agents`: renaming a background session with Ctrl+R now updates the attached session's banner immediately
* Background session worktree isolation guard now applies for non-git VCS users with `WorktreeCreate` hooks configured
* Plugin marketplace add/update now respects `CLAUDE_CODE_PLUGIN_PREFER_HTTPS`
* `/plugin` now returns to the Installed list after enabling, disabling, or uninstalling a plugin
* `/doctor` now shows an exec-form example when a command hook is missing the `command` field
* Skill-listing truncation is no longer shown as a startup notification — run `/doctor` for the full breakdown
* The post-survey follow-up hint now appears after every non-dismiss survey response with context-aware copy, making it easier to share more detail via /feedback.

**Improved**

* Improved recovery from rare pre-response stream stalls — now retries streaming once instead of falling back to a slower non-streaming request
* Improved SDK/headless MCP startup: pre-wait now overlaps startup instead of blocking before the first turn (up to 2s faster with slow MCP servers)

**30 bug fixes**

* Fixed startup hanging up to 75s when `api.anthropic.com` is unreachable (captive portal, firewall, VPN issues) — side-channel API calls now time out after 15s
* Fixed garbled terminal output after a missed window-resize event (e.g. dragging a VS Code split-pane divider) — now self-heals on the next frame instead of requiring Ctrl+L
* Fixed progressive terminal display corruption (stale/garbled glyphs) that could appear in very long sessions and only cleared on terminal resize or restart
* Fixed macOS background sessions crashing with "exit 1 before init" when the project lives under a Full Disk Access-protected folder (regression in 2.1.143)
* Fixed an unrecoverable conversation when reading a file whose image extension doesn't match its contents (e.g. HTML saved as .png) — now falls back to text
* Fixed `/branch` failing with "No conversation to branch" after entering a worktree or in some background sessions
* Fixed pressing Escape in the AskUserQuestion notes field aborting the turn instead of returning to answer selection
* Fixed model selection not applying when changed via the IDE model picker or `applyFlagSettings` after startup
* Fixed Bedrock and Vertex users unable to select "Opus (1M context)" from the `/model` picker (regression in v2.1.129)
* Fixed remote-session login failing with "Can't access this organization" for users with `forceLoginMethod` and `forceLoginOrgUUID` set
* Fixed MCP servers with paginated `tools/list` responses only returning the first page, silently dropping tools
* Fixed MCP images with unsupported MIME types (e.g. SVG) breaking the conversation — now saved to disk and referenced in the tool result
* Fixed file descriptor exhaustion when a build runs inside a skill directory — non-`.md` files no longer trigger skill reloads
* Fixed session title being generated from plugin monitor output instead of the user's first prompt
* Fixed Skill tool failing with permission error in headless mode (regression in v2.1.141)
* Fixed plugins enabled in your own settings showing "not cached" errors after first load on a fresh machine; plugins enabled only by a project's `.claude/settings.json` now show an actionable `claude plugin install` hint
* Fixed `claude mcp list` silently reporting no servers when `.mcp.json` can't be parsed (e.g. using VS Code's `"servers"` key instead of `"mcpServers"`) — now shows configuration errors
* Fixed background side-queries on custom `ANTHROPIC_BASE_URL` setups and Bedrock Mantle not using Haiku — now falls back correctly when a first-party API key is configured or no Haiku model is set
* Fixed scrolling in attached background sessions on Windows — PgUp/PgDn, mouse wheel, and Ctrl+O transcript navigation now work
* Fixed a crash when closing the terminal while attached to a background session
* Fixed on Windows, pressing ← in `claude agents` leaving the list unresponsive to keyboard input
* Fixed ghost characters at the left edge when switching panes in Agent View on Windows Terminal with CJK content
* Fixed Edit/Write refusing with "background session hasn't isolated its changes yet" right after detaching a session that was already editing in place
* Fixed `claude respawn <id>` on a stopped background session showing "stopped" instead of running
* Fixed `/resume` picker not showing sessions forked from a background session
* Fixed opening a session from `claude agents` or running `claude logs <id>` hanging when the background service is unresponsive — now times out after 10s with a recovery hint
* Fixed background Bash tasks spawned by subagents staying "Running" in SDK task panels after the process exits
* Fixed completed or stopped background sessions briefly failing to wake being permanently marked as a startup crash
* Fixed markdown links in `claude agents` attached sessions rendering as plain text instead of clickable hyperlinks
* Fixed custom `spinnerVerbs` applying to the post-turn duration message — past-tense built-ins like "Worked for 5s" are restored there

**2.1.143**

May 15, 2026

**Added**

* Added plugin dependency enforcement: `claude plugin disable` now refuses when another enabled plugin depends on the target (with a copy-pasteable disable-chain hint), and `claude plugin enable` force-enables transitive dependencies
* Added projected context cost (per-turn and per-invocation token estimates) to the `/plugin` marketplace browse pane
* Added `worktree.bgIsolation: "none"` setting to let background sessions edit the working copy directly without `EnterWorktree`, for repos where worktrees are impractical

**Changed**

* PowerShell tool now passes `-ExecutionPolicy Bypass`. Opt out with `CLAUDE_CODE_POWERSHELL_RESPECT_EXECUTION_POLICY=1`
* Background sessions now preserve the model and effort level you set after waking from idle
* Shift+Tab in attached agent sessions now includes auto mode in the cycle
* The PowerShell tool is now enabled by default on Windows for Bedrock, Vertex, and Foundry users. Opt out with `CLAUDE_CODE_USE_POWERSHELL_TOOL=0`.
* `claude agents` now accepts `--add-dir`, `--settings`, `--mcp-config`, and `--plugin-dir` and applies them to the dashboard and to background sessions dispatched from it
* `claude agents` accepts `--permission-mode`, `--model`, `--effort`, and `--dangerously-skip-permissions` to set defaults for sessions dispatched from the view
* `claude --bg --dangerously-skip-permissions` now persists across retire→wake
* Worktree cleanup no longer falls back to `rm -rf` when `git worktree remove` fails, preventing loss of gitignored or in-progress files
* `/bg` now preserves `--mcp-config`, `--settings`, `--add-dir`, `--plugin-dir`, and `--strict-mcp-config`, so backgrounded sessions keep their MCP servers and settings across respawn.
* Background sessions launched from `claude agents` now honor `permissions.defaultMode` from settings.json (was previously overridden to auto mode)
* `/bg` and `←`-detach now preserve `--fallback-model`, so backgrounded workers degrade to the fallback model on overload instead of hard-failing.
* `/bg` and `←`-detach now preserve `--allow-dangerously-skip-permissions`, so the forked worker keeps bypass-permissions available in its Shift+Tab cycle.

**18 bug fixes**

* Fixed a corrupt `.credentials.json` with a non-array `scopes` value hanging the CLI on startup or silently aborting OAuth token refresh
* Fixed right-click paste in `claude agents` on Windows Terminal and WSL
* Fixed stop hooks that block repeatedly looping forever — the turn now ends with a warning after 8 consecutive blocks (override via `CLAUDE_CODE_STOP_HOOK_BLOCK_CAP`)
* Fixed Esc/Ctrl+C not cancelling a pending `/loop` wakeup while Claude is idle between iterations
* Fixed `/goal` evaluator firing while background shells or delegated subagents are still running
* Fixed `NO_COLOR`/`FORCE_COLOR` in settings.json `env` stripping Claude Code's own UI colors — they now apply to subprocesses only
* Fixed agent view spawning repeated PowerShell processes on Windows when listing sessions
* Fixed `/bg` without a prompt sending "continue" to the forked session — the fork now waits for input
* Fixed `--agent <name>` not finding plugin-contributed agents without the `plugin:` prefix
* Fixed deleting a session from agent view not removing its transcript file
* Fixed stale-fragment rendering when scrolling in attached background sessions on Windows Terminal
* Fixed background agents false-positive worker-stall detection storm after host sleep or macOS App Nap
* Fixed 5xx error messages pointing at status.claude.com instead of naming the configured gateway or cloud provider
* Fixed background sessions silently capturing IDE file references into the warm spare's input, which caused the reference to be prepended to the next prompt dispatched from `claude agents`
* Fixed background-job sessions on macOS getting "Operation not permitted" errors when reading files under `~/Documents`, `~/Desktop`, or `~/Downloads`, even with Full Disk Access granted.
* Fixed: on Windows, pressing ← in `claude agents` while a response was streaming could leave the agents list unresponsive to all input
* Fixed: background daemon spawn now falls back to the running binary when the `~/.local/bin/claude` launcher is missing or non-executable
* Fixed `claude agents --allow-dangerously-skip-permissions` defaulting dispatched sessions to bypass mode instead of making it available in the permission cycle

**2.1.142**

May 14, 2026

**Added**

* Added new `claude agents` flags: `--add-dir`, `--settings`, `--mcp-config`, `--plugin-dir`, `--permission-mode`, `--model`, `--effort`, and `--dangerously-skip-permissions` to configure dispatched background sessions

**Changed**

* Fast mode now uses Opus 4.7 by default (previously Opus 4.6). Set `CLAUDE_CODE_OPUS_4_6_FAST_MODE_OVERRIDE=1` to pin fast mode to Opus 4.6
* Plugins with a root-level `SKILL.md` and no `skills/` subdirectory are now surfaced as a skill
* The `/plugin` details pane and `claude plugin details` now show LSP servers a plugin provides
* `/web-setup` warns before replacing an existing GitHub App connection
* Removed stale `/model claude-sonnet-4-20250514` suggestion from Usage Policy refusal messages

**Improved**

* Improved reactive compaction: the first summarize attempt now seeds from the original request's overflow size, avoiding a wasted near-full-context retry
* Improved hook configuration error: configuring a prompt- or agent-type hook for `SessionStart`/`Setup`/`SubagentStart` now shows a clear "use a command-type hook instead" error

**16 bug fixes**

* Fixed `MCP_TOOL_TIMEOUT` not raising the per-request fetch timeout for remote HTTP and SSE MCP servers, which capped tool calls at 60 seconds regardless of the configured value
* Fixed background sessions not recognizing pre-existing git worktrees, blocking Edit while EnterWorktree refused to create a duplicate
* Fixed background sessions disappearing and daemon reconnect failing after macOS sleep/wake — the daemon now detects clock jumps instead of treating them as elapsed idle time
* Fixed daemon not exiting cleanly after the binary is upgraded (e.g. `brew upgrade`), causing dispatched agents to crash-loop on the deleted path
* Fixed background agents crash-looping when the Claude-in-Chrome extension is connected without a shared tab
* Fixed clicking links in an attached `claude agents` session — the background worker's headless browser shim no longer applies while attached
* Fixed `claude agents` "v to open in editor" using the daemon's default editor instead of your shell's `$EDITOR`/`$VISUAL`
* Fixed `claude agents` deadlocking on Windows with network-drive working directories; Ctrl+C now works during startup
* Fixed background-color bleed when attaching to a `claude agents` session from Apple Terminal or other 256-color-only terminals
* Fixed `claude --bg --dangerously-skip-permissions` not persisting across retire/wake
* Fixed session titles being derived from the URL when the first message is a link
* Fixed redundant `set_model` requests from remote clients injecting duplicate `/model` breadcrumbs into the transcript
* Fixed plugins using `skills: ["./"]` showing a false "path escapes plugin directory" error
* Fixed plugin cache cleanup deleting the active plugin version directory when no installation metadata is present
* Fixed `/plugin` browse pane showing "0 installs" for newly published plugins
* Fixed plugin advisories not naming every `plugin.json` key that shadows a default folder

**2.1.141**

May 13, 2026

**Added**

* Added `terminalSequence` field to hook JSON output so hooks can emit desktop notifications, window titles, and bells without a controlling terminal
* Added `CLAUDE_CODE_PLUGIN_PREFER_HTTPS` to clone GitHub plugin sources over HTTPS instead of SSH, for environments without a GitHub SSH key
* Added `ANTHROPIC_WORKSPACE_ID` environment variable for workload identity federation — scopes the minted token to a specific workspace when the federation rule covers more than one
* Added `claude agents --cwd <path>` to scope the session list to a directory
* Rewind menu: added "Summarize up to here" to compress earlier context while keeping recent turns intact

**Changed**

* `/feedback` can now include recent sessions (last 24 hours or 7 days) for issues spanning more than the current session
* Auto mode permission dialog now explains when a `permissions.ask` rule caused the prompt
* Restored the "view diff in your IDE" option on file-edit permission prompts when an IDE is connected
* Background agents launched via `/bg` or `←←` now preserve the current permission mode instead of reverting to default
* `claude agents`: agents that finish work but leave a background shell running now move to Completed instead of staying under Working
* Bedrock: `awsCredentialExport` now always runs when configured instead of being skipped when ambient AWS credentials resolve, fixing auth for cross-account access
* \[VSCode] Voice mode: the WSL error now suggests installing `sox libsox-fmt-pulse` for WSLg users
* `claude agents`: launching a session no longer fails when the pre-warmed background worker is unhealthy — now falls back to a fresh launch
* `claude agents` no longer shows empty placeholder sessions left over from backgrounding a fresh REPL, and shows onboarding text when entered via ← with no other agents
* Empty idle background sessions left over from `←` are now automatically retired by the daemon after 5 minutes

**Improved**

* Improved spinner feedback during long thinking periods — the spinner now warms to amber after 10 seconds to signal Claude is still working
* Improved plugin menu navigation: `→`/Tab switch tabs, `↑` moves to the tab strip, and tab headers and search box are clickable in fullscreen mode

**44 bug fixes**

* Fixed background side-queries sending an unavailable Haiku model ID on Bedrock/Vertex/Foundry/gateway when no `ANTHROPIC_SMALL_FAST_MODEL` override is set — now falls back to the main-loop model
* Fixed `claude daemon status` and `/doctor` on Windows throwing when the daemon pipe key file is locked or unreadable — now shows the underlying error instead of an opaque failure
* Fixed `claude agents` showing the agent-type list instead of the dashboard when launched through a wrapper that adds flags
* Fixed `claude agents` opening a crashed session firing redundant dispatches when the working directory was deleted
* Fixed background jobs on a custom `ANTHROPIC_BASE_URL` gateway not getting auto-named — the namer now uses the main model when no Haiku model is configured
* Fixed `/model` in one session silently changing the autocompact threshold in other concurrent sessions
* Fixed switching permission mode while a tool-permission prompt is open not auto-dismissing the prompt when the new setting permits the tool
* Fixed pressing Enter while a permission/dialog prompt is open also submitting text in the input box
* Fixed hooks receiving a non-existent `transcript_path` after `EnterWorktree` switches the working directory
* Fixed markdown tables with cell wrapping falling back to the vertical key-value layout instead of rendering as a bordered grid (regression in 2.1.136)
* Fixed cancelled prompts being removed from Up-arrow history when auto-restored into the input box, avoiding duplicate entries
* Fixed prompts cancelled with Ctrl+C/Esc before any response being dropped from Up-arrow history
* Fixed Ctrl+C not interrupting a running turn while in vim INSERT/VISUAL mode
* Fixed alternative `chat:submit` keybindings (e.g. `meta+enter`, `ctrl+enter`) not working when `enter` is rebound to `chat:newline`
* Fixed prompt suggestions being silently disabled when an output style was configured
* Fixed `spinnerVerbs` setting not being honored in turn-completion messages
* Fixed AskUserQuestion popup hiding the last line of preceding chat content
* Fixed Web Search status showing "Did 0 searches" when searches returned errors
* Fixed multi-line statusline output dropping or corrupting rows when any line exceeds terminal width
* Fixed light-ansi theme using invisible white for diff context lines on light backgrounds — now uses black
* Fixed error overlay dumping minified bundle source that hid the original error message
* Fixed pressing Enter after typing a feedback survey rating digit submitting it as a chat message instead of the rating
* Fixed pressing `x` on a selected subagent in the agent panel typing into the prompt instead of stopping the agent
* Fixed session title being derived from plugin monitor notifications before the user's first prompt
* Fixed "Allowed by PermissionRequest hook" repeating once per tool call under a collapsed read/search group
* Fixed `/tui` silently dropping running background shells and subagents — now refuses and asks to wait for them to finish
* Fixed welcome banner showing "API Usage Billing" on Bedrock, Vertex, Foundry, and other third-party providers — now shows the provider name
* Fixed `/mcp` server list not keeping the focused server visible in short terminals in fullscreen mode
* Fixed redaction in `/feedback` bundles producing invalid JSON for quoted values like session IDs
* Fixed desktop and third-party provider sessions incorrectly inheriting `apiKeyHelper`/`ANTHROPIC_AUTH_TOKEN` from host managed-settings
* Fixed early analytics events being silently dropped when fired before logger initialization
* Fixed `claude plugin install` failing for plugins whose marketplace `ref` no longer exists upstream when a `sha` is also pinned
* Fixed plugin details pane showing 0 MCP servers for plugins that declare them via `.mcp.json`
* Fixed plugin MCP servers with unset config variables showing a generic connection failure instead of a "config issue" message with a fix-it hint; malformed `.mcp.json` entries no longer drop other MCP servers
* Fixed MCP server configs using POSIX shell parameter expansions (e.g. `${var%pattern}`) being incorrectly flagged as missing environment variables
* Fixed MCP HTTP/SSE servers returning 403 on connect showing as "failed" instead of "needs auth"
* Fixed remote MCP servers disconnecting unnecessarily when the optional server-events stream failed to reconnect — tool calls continue over POST
* Fixed Remote Control MCP connectors all failing with 401 when the worker session token rotated mid-session
* Fixed Remote Control automatically re-enrolling a trusted device when the server rejects a stale token, instead of looping through `/login`
* Fixed a race where early OTel spans could be silently dropped in SDK/headless mode with beta tracing enabled
* Fixed custom `voice:pushToTalk` keybindings and `"space": null` unbinds being silently ignored
* Fixed Windows Alt+V image paste reporting "no image found" when the clipboard contains a screenshot
* Fixed SDK "Claude Code native binary not found" on Linux when both glibc and musl platform packages are installed
* \[VSCode] Fixed in-chat mic showing no feedback when the microphone produced only silence — now shows "No audio detected"

**2.1.140**

May 12, 2026

**Changed**

* Updated agent color palette
* Plugins now warn when a default component folder (e.g. `commands/`) is silently ignored because `plugin.json` sets the matching key. Shown in `/doctor`, `claude plugin list`, and `/plugin`.

**Improved**

* Improved Agent tool `subagent_type` matching to accept case- and separator-insensitive values (e.g. `"Code Reviewer"` resolves to `code-reviewer`)

**10 bug fixes**

* Fixed `/goal` silently hanging when `disableAllHooks` or `allowManagedHooksOnly` is set — now shows a clear message instead of an indicator that never resolves
* Fixed a regression in settings hot-reload where symlinked settings files caused misattributed change events and spurious `ConfigChange` hooks
* Fixed `claude --bg` failing with "connection dropped mid-request" when the background service was about to idle-exit
* Fixed background service startup failing on machines with enterprise endpoint security by allowing more time
* Fixed remote managed settings not retrying on 401 — now retries once with a force-refreshed token
* Fixed managed `extraKnownMarketplaces` auto-update policy not being persisted to `known_marketplaces.json`
* Fixed `/loop` scheduling redundant wakeups to poll for background tasks that already notify on completion
* Fixed a recurring event-loop stall on Windows when a missing executable (e.g. `gh`) triggered synchronous `where.exe` re-spawns on every check
* Fixed `Read` tool calls failing validation when `offset` is passed as a whitespace-padded or `+`-prefixed string
* Fixed native terminal cursor not staying at the input caret when the terminal loses focus

**2.1.139**

May 11, 2026

**Added**

* Added agent view (Research Preview): a single list of every Claude Code session — running, blocked on you, or done. Run `claude agents` to get started. See [https://code.claude.com/docs/en/agent-view](https://code.claude.com/docs/en/agent-view)
* Added `/goal` command: set a completion condition and Claude keeps working across turns until it's met. Works in interactive, `-p`, and Remote Control. Shows live elapsed/turns/tokens as an overlay panel
* Added `/scroll-speed` command to tune mouse wheel scroll speed with a live preview
* Added `claude plugin details <name>` to show a plugin's component inventory and projected per-session token cost
* Added transcript view navigation: `?` for keyboard shortcuts, `{`/`}` to jump between user prompts, `v` to toggle shortcut panel
* Added hook `args: string[]` field (exec form) that spawns the command directly without a shell, so path placeholders never need quoting
* Added hook `continueOnBlock` config option for `PostToolUse` — set to `true` to feed the hook's rejection reason back to Claude and continue the turn

**Changed**

* MCP stdio servers now receive `CLAUDE_PROJECT_DIR` in their environment, matching hooks. Plugin configs can reference `${CLAUDE_PROJECT_DIR}` in commands
* Compaction prompt now asks the model to preserve sensitive user instructions
* `/mcp` Reconnect now picks up `.mcp.json` edits without a restart, and shows the HTTP status and URL when reconnecting fails
* `/context all` per-skill token estimates now account for the model's tokenizer and show rounded values
* `claude plugin install <name>@<marketplace>` now auto-refreshes the marketplace and retries before reporting a plugin as not found
* `/plugin` installed-plugin details now show hook event names and MCP server names cleanly
* `/context` now shows the providing plugin's name for plugin-sourced skills
* Remote MCP server reconnect retry on transient failures is now enabled for all users
* API requests from subagents now carry `x-claude-code-agent-id` / `x-claude-code-parent-agent-id` headers, and `claude_code.llm_request` OTEL spans include `agent_id` / `parent_agent_id` attributes
* Remote Control, `/schedule`, claude.ai MCP connectors, and notification preferences are now disabled when `ANTHROPIC_API_KEY` / `apiKeyHelper` / `ANTHROPIC_AUTH_TOKEN` is set, even if a Claude.ai login also exists. Unset the API key to use these features
* \[VSCode] Press Cmd/Ctrl+Shift+T to reopen the most recently closed session tab, configurable via `claudeCode.enableReopenClosedSessionShortcut`

**32 bug fixes**

* Fixed a deadlock where expired credentials and the `forceRemoteSettingsRefresh` policy setting blocked `claude auth login`/`logout`/`status` with no way to recover
* Fixed `autoAllowBashIfSandboxed` not auto-approving commands with shell expansions like `$VAR` and `$(cmd)`
* Fixed a bug where a hook writing to the terminal could corrupt an on-screen interactive prompt; hooks now run without terminal access
* Fixed unbounded memory growth when an HTTP/SSE MCP server streams non-protocol data — response bodies now capped at 16 MB per SSE frame
* Fixed `Skill(name *)` permission rules — the wildcard form now works as a prefix match, matching `Bash(ls *)` behavior
* Fixed settings hot-reload not detecting edits to symlinked `~/.claude/settings.json`
* Fixed plugin details failing to load when the marketplace key differs from the manifest name
* Fixed `/model` picker "Default" row not reflecting `ANTHROPIC_DEFAULT_OPUS_MODEL`/`ANTHROPIC_DEFAULT_SONNET_MODEL` overrides
* Fixed spurious "stream idle timeout" 5 minutes after a response completed, caused by the watchdog timer not being cleared on stream cancellation
* Fixed silent `exit 1` when 10+ MCP servers are configured and the cache directory is unwritable — the error message now includes the underlying cause
* Fixed a typing cursor blinking on tab names, list pointers, and select rows in dialogs
* Fixed transcript view letter shortcuts not working after mouse click
* Fixed Bash-mode up-arrow history repeating the first entry and clobbering the in-progress draft
* Fixed pasting or dropping multiple images only inserting the last one
* Fixed hyperlinks using unreadable dark navy on dark themes — they now adapt to the active theme
* Fixed model picker showing a redundant "Current model" row for third-party users whose model is set to the `opus` alias
* Fixed legacy Opus picker entry on PAYG 3P providers resolving to the same model as the default entry
* Fixed mouse wheel scrolling speed in Cursor and VS Code 1.92–1.104; the trackpad now scrolls at a steady rate and the mouse wheel keeps \~3 lines per notch
* Fixed scroll behavior in Windows Terminal and VS Code when attached to background sessions
* Fixed MCP resources from disconnected servers lingering in `@server:` autocomplete
* Fixed two-file diff snippets over-reporting the number of truncated lines by one
* Fixed Grep results not relativizing Windows drive-letter paths and count mode reporting wrong totals for single-file paths
* Fixed border-embedded text overflowing on CJK/emoji due to visual cell width miscalculation
* Fixed fuzzy-match highlighting splitting emoji and astral-plane characters mid-pair
* Fixed skill argument names containing regex metacharacters breaking argument substitution
* Fixed ProgressBar rendering a full block for an almost-full fractional cell
* Fixed task polling and `fs.watch` being resurrected when the last subscriber leaves while a fetch is in flight
* Fixed plugin dependency resolution leaving a stale count when the manifest name differs from the source identifier
* Fixed Insights Time-of-Day chart skewing when a session has an unparseable timestamp
* Fixed keybindings using only the cmd/super/win modifier being flagged as unparseable
* Fixed `claude_code.active_time.total` OpenTelemetry metric not being emitted in `--print` mode
* Fixed `claude plugin update` not preserving cross-plugin symlinks inside a marketplace

**2.1.138**

May 9, 2026

* Internal fixes

**2.1.137**

May 9, 2026

* \[VSCode] Fixed extension failing to activate on Windows

**2.1.136**

May 8, 2026

**Added**

* Added `CLAUDE_CODE_ENABLE_FEEDBACK_SURVEY_FOR_OTEL` to re-enable the session quality survey for enterprises capturing responses through OpenTelemetry
* Added `settings.autoMode.hard_deny` for auto mode classifier rules that block unconditionally regardless of user intent or allow exceptions

**Changed**

* WSL2: image paste from Windows clipboard now works via a PowerShell fallback when xclip/wl-paste cannot read image data
* Changed plugin marketplace removal key to `d` (matching delete elsewhere) instead of `r` which collided with retry

**Improved**

* Improved visual consistency across slash command dialogs: standardized footer hints, dialog spacing, and arrow-key styling, and the dialog frame now appears immediately during loading instead of popping in after
* Improved error message when `--worktree` collides with an existing or stale worktree

**46 bug fixes**

* Fixed MCP servers configured in `.mcp.json`, plugins, and claude.ai connectors silently disappearing after `/clear` in the VS Code extension, JetBrains plugin, and Agent SDK
* Fixed a rare login loop where a concurrent credential write could overwrite a freshly-rotated OAuth token and force re-login
* Fixed MCP OAuth refresh tokens being lost when multiple servers refresh concurrently — users with several remote MCP servers should no longer need daily re-authentication
* Fixed an API error (400) when extended thinking emitted a redacted thinking block after a tool call
* Fixed `--resume` / `--continue` not finding sessions when the project path contains underscores
* Fixed plan mode not blocking file writes when a matching `Edit(...)` allow rule exists
* Fixed plugin `Stop`/`UserPromptSubmit` hooks failing when cache cleanup deletes a version still in use by a running session
* Fixed colors appearing at wrong positions in bash command output and markdown code blocks
* Fixed ReasonML diffs rendering corrupted "undefined" text artifacts at word-diff boundaries
* Fixed worktree exit dialog warning about uncommitted files in the wrong directory after worktree removal
* Fixed `@` file picker not matching files created mid-session in small non-git directories
* Fixed `@`-mention file picker not finding files in directories with more than 100 entries
* Fixed failed tool calls not being click-to-expand in fullscreen mode when their output was truncated
* Fixed Backspace and Ctrl+Backspace getting swapped after using Ctrl+G to open an external editor on terminals with persistent extended-key modes
* Fixed `/usage` weekly reset showing time of day instead of the calendar date
* Fixed welcome banner ellipsis causing column overflow on CJK terminals
* Fixed `/insights` crash when session history contains tool calls with malformed input fields
* Fixed a renderer crash when a tool's collapsibility classification changes mid-session
* Fixed a `skills` entry in `plugin.json` hiding the plugin's default `skills/` directory, and listing a file path now shows an error instead of failing silently
* Fixed IDE shell-integration lock files not respecting `CLAUDE_CONFIG_DIR`
* Fixed trailing whitespace in copied terminal output during streaming
* Fixed plugin uninstall and enable/disable not matching slugs case-insensitively
* Fixed tool error truncation marker showing a negative count for surrogate-pair strings
* Fixed env vars from `CLAUDE_ENV_FILE` SessionStart hooks going stale after `/resume` or `/clear`
* Fixed `/branch` saving a multi-line session title when given a pasted multi-line name
* Fixed a stray leading space on the second line of wrapped text at the column boundary
* Fixed Esc not dismissing dialogs in `/install-github-app`, `/desktop`, `/resume`, and `/web-setup`
* Fixed `/doctor` MCP schema errors not naming the missing field or showing the source file path
* Fixed Bash permission prompts showing an internal parser diagnostic instead of a user-readable explanation
* Fixed plugin slash commands with spaces (e.g. `/myplugin review`) not resolving to their namespaced form
* Fixed `AskUserQuestion` discarding multi-select answers when supplied as an array
* Fixed `/clear <name>` not labeling the cleared session for `/resume`
* Fixed `CronList` output missing qualifiers and the scheduled prompt
* Fixed "Jump to bottom" overlay leaving color artifacts on CJK characters in fullscreen mode
* Fixed wide markdown tables leaving a stale bordered render in terminal scrollback while streaming
* Fixed pasted text being silently dropped when a long prompt with a pasted-text placeholder was auto-truncated
* Fixed `/release-notes` getting stuck on an old version after a failed changelog refresh
* Fixed `/mcp` server list not scrolling when there are more servers than fit in the terminal
* Fixed mid-input slash command autocomplete not working after an initial slash command
* Fixed scrolling to bottom re-engaging auto-follow with `autoScrollEnabled: false`
* Fixed prompt suggestions being auto-submitted by Enter on an empty input instead of requiring Tab or arrow to accept
* Fixed keyboard shortcut hints not reflecting rebound keys from `keybindings.json`
* Fixed `/settings` language change being reverted on Escape after confirming
* Fixed `/terminal-setup` only appearing in autocomplete on exact name match instead of partial prefixes
* Fixed "Chat about this" on an `AskUserQuestion` dialog erasing the question text
* Fixed MCP tool results being invisible when the server returns content blocks

**2.1.133**

May 7, 2026

**Added**

* Added `worktree.baseRef` setting (`fresh` | `head`) to choose whether `--worktree`, `EnterWorktree`, and agent-isolation worktrees branch from `origin/<default>` or local `HEAD`. **Note:** the default `fresh` changes `EnterWorktree`'s base back to `origin/<default>` (it has been local `HEAD` since 2.1.128) — set `worktree.baseRef: "head"` to keep unpushed commits in new worktrees
* Added `sandbox.bwrapPath` and `sandbox.socatPath` managed settings (Linux/WSL) to specify custom bubblewrap and socat binary locations
* Added `parentSettingsBehavior` admin-tier key (`'first-wins' | 'merge'`) to let admins opt SDK `managedSettings` (parent tier) into the policy merge

**Changed**

* Hooks now receive the active effort level via the `effort.level` JSON input field and the `$CLAUDE_EFFORT` environment variable, and Bash tool commands can read `$CLAUDE_EFFORT`
* `claude --help` now lists `--remote-control` alongside `--remote-control-session-name-prefix`

**Improved**

* Improved focus mode behavior
* Improved memory usage by releasing warm-spare background workers under memory pressure

**10 bug fixes**

* Fixed parallel sessions all dead-ending at 401 after a refresh-token race wiped shared credentials
* Fixed `Edit`/`Write` allow rules scoped to a drive root (`C:\`) or POSIX `/` matching incorrectly and always prompting
* Fixed an unhandled rejection (`ECOMPROMISED`) when a history or session-log file lock is compromised by clock skew or slow disk
* Fixed pressing Esc during conversation compaction showing a spurious "Error compacting conversation" notification
* Fixed `HTTP(S)_PROXY` / `NO_PROXY` / mTLS not being respected for the full MCP OAuth flow including discovery, dynamic client registration, token exchange, and token refresh
* Fixed Read/Write/Edit being denied on mapped network drives passed via `--add-dir` / SDK `additionalDirectories`
* Fixed Remote Control stop/interrupt from claude.ai not fully canceling the CLI session the same way local Esc does, causing queued messages to never advance after interrupting a stuck tool or prompt
* Fixed `/effort` in one session unexpectedly changing the effort level of other concurrent sessions, and a related issue where an IDE effort change could be silently dropped
* Fixed subagents not discovering project, user, or plugin skills via the Skill tool
* \[VSCode] Fixed `claudeCode.claudeProcessWrapper` failing with "Unsupported platform" when the extension build doesn't bundle a Claude binary

**2.1.132**

May 6, 2026

**Added**

* Added `CLAUDE_CODE_SESSION_ID` environment variable to the Bash tool subprocess environment, matching the `session_id` passed to hooks
* Added `CLAUDE_CODE_DISABLE_ALTERNATE_SCREEN=1` env var to opt out of the fullscreen alternate-screen renderer and keep the conversation in the terminal's native scrollback
* Added a "Pasting…" footer hint while a Ctrl+V image paste is being read from the clipboard

**Changed**

* Updated the `/tui fullscreen` startup banner to describe additional renderer benefits (lower memory usage, mouse support, auto-copy on select)

**Improved**

* Improved visual consistency in slash command dialogs and `/login`, `/upgrade`, `/extra-usage` dialog spacing

**23 bug fixes**

* Fixed external SIGINT (e.g. IDE stop button, `kill -INT`) not running graceful shutdown — terminal modes are now restored and the `--resume` hint is printed instead of an abrupt exit
* Fixed an uncaught exception when the terminal is closed or SSH disconnects mid-session under the native build
* Fixed `--resume` failing with `no low surrogate in string` when a tool error truncation split an emoji; pre-corrupted sessions are sanitized on load
* Fixed `--permission-mode` flag being ignored when resuming a plan-mode session with `-p --continue`/`--resume`, and plan mode not being re-applied after `ExitPlanMode` within the same session
* Fixed fullscreen mode showing a blank screen after laptop sleep/wake or Ctrl+Z/`fg` until the next keystroke or stream output
* Fixed cursor landing mid-grapheme on Ctrl+E/A/K/U/arrow keys when an Indic conjunct or ZWJ emoji wraps across lines
* Fixed vim operators corrupting text containing decomposed (NFD) accented characters
* Fixed pasting text starting with `/` silently swallowing the input or triggering an unknown-command reply
* Fixed pasting dumping stray escape sequences into the prompt when focus events or mouse-tracking reports interleave with the bracketed paste
* Fixed mouse wheel scrolling being too fast in Cursor and VS Code 1.92–1.104 due to an upstream xterm.js bug
* Fixed scroll-wheel handling in JetBrains IDE 2025.2 terminals (spurious arrow keys, wrong-direction events, runaway acceleration)
* Fixed `/usage` Ctrl+S hanging when copying the stats screenshot to the clipboard on Linux/X11
* Fixed `/terminal-setup` showing a contradictory error in Windows Terminal — Shift+Enter is natively supported there
* Fixed `/effort` picker not reflecting the `CLAUDE_CODE_EFFORT_LEVEL` env var override
* Fixed `/status` showing the wrong default model for some users
* Fixed slash command autocomplete popup being capped at \~3–5 visible commands instead of scaling with terminal height
* Fixed statusline `context_window` token counts reflecting cumulative session totals instead of current context usage
* Fixed Alt+T (thinking toggle) not working on macOS terminals without "Option as Meta" enabled (iTerm2, Terminal.app defaults)
* Fixed dead keyboard input on Windows after re-opening a background session from `claude agents`
* Fixed unbounded memory growth (10GB+ RSS) when a stdio MCP server writes non-protocol data to stdout
* Fixed MCP servers that connect but fail `tools/list` silently showing 0 tools — they now retry once and show "connected · tools fetch failed" in `/mcp`
* Fixed unauthorized claude.ai MCP connectors showing as "failed" instead of "needs auth", and headless `-p` mode retrying non-transient 4xx connection failures
* Fixed Bedrock and Vertex 400 errors when `ENABLE_PROMPT_CACHING_1H` is set

**2.1.131**

May 6, 2026

* Fixed VS Code extension failing to activate on Windows due to a hardcoded build path in the bundled SDK (`createRequire` polyfill bug)
* Fixed Mantle endpoint authentication failing with missing `x-api-key` header

**2.1.129**

May 6, 2026

**Added**

* Added `--plugin-url <url>` flag to fetch a plugin `.zip` archive from a URL for the current session
* Added `CLAUDE_CODE_FORCE_SYNC_OUTPUT=1` env var to force-enable synchronized output on terminals that auto-detection misses (e.g. Emacs `eat`)
* Added `CLAUDE_CODE_PACKAGE_MANAGER_AUTO_UPDATE`: when set on Homebrew or WinGet installations, Claude Code runs the upgrade command in the background and prompts to restart

**Changed**

* Plugin manifests: `themes` and `monitors` should now be declared under `"experimental": { ... }`. Top-level declarations still work but `claude plugin validate` will warn
* Gateway `/v1/models` discovery for the `/model` picker is now opt-in via `CLAUDE_CODE_ENABLE_GATEWAY_MODEL_DISCOVERY=1` (was automatic in 2.1.126–2.1.128)
* Ctrl+R history picker now defaults to searching all prompts across all projects, matching pre-2.1.124 behavior. Press Ctrl+S to narrow to the current project or session
* Third-party deployments (Bedrock, Vertex, Foundry, or `ANTHROPIC_BASE_URL` gateway) no longer see spinner tips pointing at first-party Anthropic surfaces
* `skillOverrides` setting now works: `off` hides from model and `/`, `user-invocable-only` hides from model only, `name-only` collapses description
* The `claude_code.pull_request.count` OTel metric now counts PRs/MRs created via MCP tools, not just shell commands
* Policy refusal error messages now include the API Request ID for easier support debugging

**17 bug fixes**

* Fixed API errors with unrecognized 400 status codes showing raw JSON instead of the underlying error message
* Fixed `/clear` not resetting the terminal tab title after a conversation
* Fixed session title chip from `/rename` disappearing while a permission or other dialog is active
* Fixed agent panel below the prompt being hidden when subagents are running (regression in 2.1.122)
* Fixed external-editor handoff (Ctrl+G) blanking the conversation history above the prompt
* Fixed `/context` dumping its rendered ASCII visualization grid into the conversation, wasting \~1.6k tokens per call
* Fixed `/agents` Library list arrow-key navigation: the highlighted agent now stays visible when the list exceeds the viewport
* Fixed `/branch` success message not including the new branch's session id for `/resume`
* Fixed bold headers with keycap/ZWJ/skin-tone emoji losing trailing characters in fullscreen mode
* Fixed server-managed settings policy not applying for enterprise/team users whose stored OAuth credentials lacked the `user:inference` scope
* Fixed OAuth refresh race after wake-from-sleep that could log out all running sessions
* Fixed 1-hour prompt cache TTL being silently downgraded to 5 minutes
* Fixed cache-miss warning appearing spuriously after `/clear` or compaction when changing `/effort` or `/model`
* Fixed `Bash(mkdir *)`, `Bash(touch *)` and similar allow rules not being honored for in-project paths
* Fixed `deniedMcpServers` patterns with a `*://` scheme wildcard not matching mixed-case hostnames
* Fixed harmless WebSocket warning being logged as an error in `--debug` during voice mode
* \[VSCode] Fixed `/clear` not clearing the conversation context and displayed transcript

**2.1.128**

May 4, 2026

**Changed**

* Bare `/color` (no args) now picks a random session color
* `/mcp` now shows the tool count for connected servers and flags servers that connected with 0 tools
* `--plugin-dir` now accepts `.zip` plugin archives in addition to directories
* `--channels` now works with console (API key) authentication — console orgs with managed settings must set `channelsEnabled: true` to enable
* Updated `/model` picker: collapsed duplicate Opus 4.7 entries, and current Opus now shows as "Opus" instead of "Opus 4.7"
* Subprocesses (Bash, hooks, MCP, LSP) no longer inherit `OTEL_*` environment variables, so OTEL-instrumented apps run via the Bash tool no longer pick up the CLI's own OTLP endpoint
* MCP: `workspace` is now a reserved server name — existing servers with that name will be skipped with a warning
* Reconnecting MCP servers no longer flood the conversation with full tool-name lists on every reconnect — re-announced tools are summarized by server prefix
* SDK hosts now receive a persistent `localSettings` suggestion for Bash permission prompts, so "Always allow" writes to `.claude/settings.local.json`
* `EnterWorktree` now creates the new branch from local HEAD as documented, instead of `origin/<default-branch>` — unpushed commits are no longer dropped
* Auto mode: when the classifier can't evaluate an action, the error now includes a hint (retry, `/compact`, or run with `--debug`)
* Headless `--output-format stream-json`: `init.plugin_errors` now includes `--plugin-dir` load failures in addition to dependency demotions

**25 bug fixes**

* Fixed focus mode briefly dimming the previous response when submitting a new prompt
* Fixed stray "4;0;" desktop notification on every `/exit` in Kitty and other terminals that interpret OSC 9 as a notification
* Fixed Remote Control showing an empty "Opening your options…" message on rate limit instead of actionable upsell options
* Fixed drag-and-drop image upload hanging on "Pasting text…" when the image read fails
* Fixed crash loop when piping very large input (>10 MB) to `claude -p` via stdin
* Fixed long URLs not being individually clickable on every wrapped row in fullscreen mode
* Fixed `/plugin` Components panel showing "Marketplace 'inline' not found" for plugins loaded via `--plugin-dir`
* Fixed MCP tool results dropping images when the server returns both structured content and content blocks
* Fixed fenced code blocks inside list items carrying leading whitespace into the clipboard on copy-paste
* Fixed tab navigation in `/config` stranding focus — the tab header now stays focused so arrows and Esc keep working
* Fixed markdown link labels being lost on terminals without OSC 8 hyperlink support — links now render as `label (url)` instead of just the URL
* Fixed sessions on 1M-context models with a smaller autocompact window being falsely blocked with "Prompt is too long" before reaching the actual API limit
* Fixed parallel shell tool calls: a failing read-only command (grep, git diff, ls) no longer cancels sibling calls
* Fixed banner showing "with X effort" on models that don't support effort
* Fixed `/fast` on 3P providers fuzzy-matching to an unrelated skill instead of showing "not available"
* Fixed Bedrock default model resolving to `global.*` instead of the region-appropriate prefix
* Fixed vim mode: `Space` in NORMAL mode now moves the cursor right, matching standard vi/vim behavior
* Fixed terminal progress indicator (OSC 9;4) flickering off between tool calls — stays visible across the full turn
* Fixed `/rename` without args failing on resumed sessions whose last entry is a compact boundary
* Fixed stale "remote-control is active" status lines from prior sessions appearing after `--resume`/`--continue`
* Fixed stale `installed_plugins.json` entries pointing at deleted cache directories polluting PATH
* Fixed MCP stdio servers receiving corrupted arguments when `CLAUDE_CODE_SHELL_PREFIX` is set and an argument contains spaces or shell metacharacters
* Fixed sub-agent progress summaries missing the prompt cache (\~3× `cache_creation` reduction)
* Fixed `/plugin update` never detecting new versions of npm-sourced plugins
* Fixed sub-agent summaries firing repeatedly while a sub-agent's transcript is static, capping worst-case token cost on idle sub-agents

**2.1.126**

May 1, 2026

**Changed**

* The `/model` picker now lists models from your gateway's `/v1/models` endpoint when `ANTHROPIC_BASE_URL` points at an Anthropic-compatible gateway
* * Added `claude project purge [path]` to delete all Claude Code state for a project (transcripts, tasks, file history, config entry) — supports `--dry-run`, `-y/--yes`, `-i/--interactive`, and `--all`
* `--dangerously-skip-permissions` now bypasses prompts for writes to `.claude/`, `.git/`, `.vscode/`, shell config files, and other previously-protected paths (catastrophic removal commands still prompt as a safety net)
* `claude auth login` now accepts the OAuth code pasted into the terminal when the browser callback can't reach localhost (WSL2, SSH, containers)
* `claude_code.skill_activated` OpenTelemetry event now fires for user-typed slash commands and carries a new `invocation_trigger` attribute (`"user-slash"`, `"claude-proactive"`, or `"nested-skill"`)
* Auto mode: the spinner now turns red when a permission check stalls, instead of looking like the tool is running
* Host-managed deployments (`CLAUDE_CODE_PROVIDER_MANAGED_BY_HOST`) no longer auto-disable analytics on Bedrock/Vertex/Foundry
* Windows: PowerShell 7 installed via the Microsoft Store, MSI without PATH, or `.NET global tool` is now detected
* Windows: when the PowerShell tool is enabled, Claude now treats PowerShell as the primary shell instead of defaulting to Bash
* Read tool: removed the per-file malware-assessment reminder that could cause spurious refusals and "this is not malware" commentary on legacy models
* Bounded total size of file-modified reminders when a linter touches many files at once
* Windows: clipboard writes no longer expose copied content in process command-line arguments visible to EDR/SIEM telemetry; also fixes >22KB selections not reaching the clipboard
* PowerShell tool: bare `--` (e.g. `git diff -- file`) is no longer mis-flagged as the `--%` stop-parsing token

**19 bug fixes**

* **Security:** Fixed `allowManagedDomainsOnly` / `allowManagedReadPathsOnly` being ignored when a higher-priority managed-settings source lacked a `sandbox` block
* Fixed pasting an image larger than 2000px breaking the session — images are now downscaled on paste, and oversized images in history are automatically removed and the request retried
* Fixed showing the login screen for "OAuth not allowed for organization" errors — now shows guidance to contact your admin
* Fixed OAuth login failing with timeout on slow or proxied connections, in IPv6-only devcontainers, and when the browser callback can't reach localhost
* Fixed a rare race where a concurrent credential write could clear a valid OAuth refresh token
* Fixed API retry countdown sticking at "0s" instead of counting down between attempts
* Fixed "Stream idle timeout" error after waking Mac from sleep mid-request
* Fixed background and remote sessions falsely aborting with "Stream idle timeout" during long model thinking pauses
* Fixed a hang where the assistant could finish thinking but show no output after a run of empty turns
* Fixed overly fast trackpad scrolling in Cursor and VS Code 1.92–1.104 integrated terminals
* Fixed claude.ai MCP connectors being suppressed by manual servers stuck in needs-auth state
* Fixed Japanese/Korean/Chinese text rendering as garbled characters on Windows in no-flicker mode
* Fixed `Ctrl+L` clearing the prompt input — it now only forces a screen redraw, matching readline behavior
* Fixed deferred tools (WebSearch, WebFetch, etc.) not being available to skills with `context: fork` and other subagents on their first turn
* Fixed plan-mode tools being unavailable in interactive sessions launched with `--channels`
* Fixed `/plugin` Uninstall reporting "Enabled" instead of "Uninstalled"
* Fixed `/remote-control` retries appearing stuck on "connecting…" — each retry now shows its result
* Fixed Remote Control failure notification not showing the error reason for initial connection failures
* Fixed Agent SDK hang when the model emits a malformed tool name in a parallel tool call batch

**2.1.123**

April 29, 2026

* Fixed OAuth authentication failing with a 401 retry loop when `CLAUDE_CODE_DISABLE_EXPERIMENTAL_BETAS=1` is set

**2.1.122**

April 28, 2026

**Added**

* Added `ANTHROPIC_BEDROCK_SERVICE_TIER` environment variable to select a Bedrock service tier (`default`, `flex`, or `priority`), sent as the `X-Amzn-Bedrock-Service-Tier` header
* OpenTelemetry: added `claude_code.at_mention` log event for `@`-mention resolution

**Changed**

* Pasting a PR URL into the `/resume` search box now finds the session that created that PR (GitHub, GitHub Enterprise, GitLab, and Bitbucket)
* `/mcp` now shows claude.ai connectors hidden by a manually-added server with the same URL, with a hint to remove the duplicate
* Clarified the `/mcp` message shown when an MCP server is still unauthorized after the browser sign-in flow
* OpenTelemetry: numeric attributes on `api_request`/`api_error` log events are now emitted as numbers, not strings
* Voice mode: keybindings bound to Caps Lock now show an error since terminals don't deliver Caps Lock as a key event

**11 bug fixes**

* Fixed `/branch` producing forks that fail with "tool_use ids were found without tool_result blocks" when the source session contained entries from rewound timelines
* Fixed `/model` not showing the Effort option for Bedrock application inference profile ARNs, and those ARNs not receiving `output_config.effort`
* Fixed Vertex AI / Bedrock returning `invalid_request_error: output_config: Extra inputs are not permitted` on session-title generation and other structured-output queries
* Fixed Vertex AI `count_tokens` endpoint returning 400 errors for users behind proxy gateways
* Fixed `spinnerTipsOverride.excludeDefault` not suppressing the time-based spinner tips
* Fixed ToolSearch missing MCP tools that connected after session start in nonblocking mode
* Fixed `!exit` / `!quit` in bash mode terminating the CLI instead of running as a shell command
* Fixed images sent to newer models being resized to 2576px per side instead of the correct 2000px maximum
* Fixed remote control session idle status redrawing twice per second, which could flood `tmux -CC` control pipes and pause the terminal
* Fixed assistant messages appearing blank in some sessions due to a stale view preference
* Fixed a malformed hooks entry in `settings.json` no longer invalidating the entire file

**2.1.121**

April 28, 2026

**Added**

* Added `alwaysLoad` option to MCP server config — when `true`, all tools from that server skip tool-search deferral and are always available
* Added `claude plugin prune` to remove orphaned auto-installed plugin dependencies; `plugin uninstall --prune` cascades
* Added a type-to-filter search box to `/skills` so you can find a skill in long lists without scrolling
* OpenTelemetry: added `stop_reason`, `gen_ai.response.finish_reasons`, and `user_system_prompt` (gated behind `OTEL_LOG_USER_PROMPTS`) to LLM request spans

**Changed**

* PostToolUse hooks can now replace tool output for all tools via `hookSpecificOutput.updatedToolOutput` (previously MCP-only)
* Fullscreen mode: typing into the prompt no longer jumps scroll back to the bottom after you've scrolled up to read earlier output
* Dialogs that overflow the terminal are now scrollable with arrow keys, PgUp/PgDn, home/end, and mouse wheel in both fullscreen and non-fullscreen modes
* Clicking any line of a long URL that wraps across rows in fullscreen mode now opens the full URL
* SDK and `claude -p`: `CLAUDE_CODE_FORK_SUBAGENT=1` now works in non-interactive sessions
* `--dangerously-skip-permissions` no longer prompts for writes to `.claude/skills/`, `.claude/agents/`, and `.claude/commands/`
* `/terminal-setup` now enables iTerm2's "Applications in terminal may access clipboard" setting so `/copy` works, including from tmux
* MCP servers that hit a transient error during startup now auto-retry up to 3 times instead of staying disconnected
* The terminal tab session title is now generated in your configured `language` setting
* Claude.ai connectors with the same upstream URL are now deduplicated instead of appearing as duplicates
* Vertex AI: support X.509 certificate-based Workload Identity Federation (mTLS ADC)
* Faster startup after upgrading: removed the Recent Activity panel from the release-notes splash
* LSP diagnostic summaries now expand on click/ctrl+o and show the expand hint
* SDK: `mcp_authenticate` now supports `redirectUri` for custom scheme completion and claude.ai connectors
* \[VSCode] Voice dictation now respects the `accessibility.voice.speechLanguage` setting when no Claude Code language is configured
* \[VSCode] `/context` now opens a native token usage dialog
* Reduced peak file descriptor usage during `find` in the Bash tool on large directory trees

**18 bug fixes**

* Fixed unbounded memory growth (multi-GB RSS) when processing many images in a session
* Fixed `/usage` leaking up to \~2GB of memory on machines with large transcript histories
* Fixed memory leak when long-running tools fail to emit a clear progress event
* Fixed Bash tool becoming permanently unusable when the directory Claude was started in is deleted or moved mid-session
* Fixed `--resume` crashing on startup in external builds
* Fixed `--resume` failing on large sessions when a transcript line was corrupted by an unclean shutdown — the corrupt line is now skipped
* Fixed `thinking.type.enabled is not supported` error when using Bedrock application inference profile ARNs
* Fixed Microsoft 365 MCP OAuth failing with duplicate or unsupported `prompt` parameter
* Fixed scrollback duplication when pressing Ctrl+L or triggering a redraw in non-fullscreen mode on tmux, GNOME Terminal, Windows Terminal, and Konsole
* Fixed claude.ai MCP connectors silently disappearing when the connector-list fetch hits a transient auth error at startup
* Fixed "Always allow" rules for built-in tools in remote sessions not surviving worker restarts
* Fixed `NO_PROXY` not being respected for all HTTP clients when set via `managed-settings.json` under the native build
* Fixed managed settings approval prompt exiting the session even when accepted — now applies settings and continues
* Fixed `/usage` returning "rate limited" after a stale OAuth token — now refreshes automatically
* Fixed invalid legacy enum values in `settings.json` invalidating the entire settings file
* Fixed `/usage` dialog content being clipped when no-flicker mode is off
* Fixed `/focus` showing "Unknown command" when the fullscreen renderer is off — now explains how to enable it
* Fixed embedded grep/find/rg shell wrappers failing when the running binary is deleted mid-session — now falls back to installed tools

**2.1.120**

April 28, 2026

**Added**

* Added `claude ultrareview [target]` subcommand to run `/ultrareview` non-interactively from CI or scripts — prints findings to stdout (`--json` for raw output) and exits 0 on completion or 1 on failure

**Changed**

* Windows: Git for Windows (Git Bash) is no longer required — when absent, Claude Code uses PowerShell as the shell tool
* Skills can now reference the current effort level with `${CLAUDE_EFFORT}` in their content
* Set `AI_AGENT` environment variable for subprocesses so `gh` can attribute traffic to Claude Code
* Spinner tips that recommend installing the desktop app or creating skills/agents are now hidden when you already have them
* Show a "use PgUp/PgDn to scroll" hint when the terminal sends arrow keys instead of scroll events
* Faster session start when you have many claude.ai connectors configured but not authorized
* The auto mode denial message now links to the configuration docs
* `claude plugin validate` now accepts `$schema`, `version`, and `description` at the top level of `marketplace.json` and `$schema` in `plugin.json`
* Auto-compact in auto mode now displays `auto` (lowercase, no token count) instead of a misleading token value
* \[VSCode] `/usage` now opens the native Account & Usage dialog instead of returning plain-text session cost
* \[VSCode] Voice dictation now respects the `language` setting in `~/.claude/settings.json`

**10 bug fixes**

* Fixed pressing Esc during a stdio MCP tool call closing the entire server connection (regression in 2.1.105)
* Fixed `/rewind` and other interactive overlays not responding to keyboard input after launching with `claude --resume`
* Fixed terminal scrollback duplication in non-fullscreen mode (resize, dialog dismiss, long sessions)
* Fixed `DISABLE_TELEMETRY` / `CLAUDE_CODE_DISABLE_NONESSENTIAL_TRAFFIC` not suppressing usage metrics telemetry for API and enterprise users
* Fixed false-positive "Dangerous rm operation" permission prompts in auto mode for multi-line bash commands containing both a pipe and a redirect
* Fixed long selection menus clipping below the terminal in fullscreen mode — the focused option now stays on screen as you scroll
* Fixed Write tool output collapsing instead of expanding when clicking "+N lines" in fullscreen
* Fixed slash command picker jumping while typing, and improved highlight to only match contiguous substrings in blue
* Fixed `/plugin` marketplace failing to load when one entry uses an unrecognized source format — that entry is shown but installing it prompts you to update
* Fixed `find` in the Bash tool exhausting open file descriptors on large directory trees, causing host-wide crashes (macOS/Linux native builds)

**2.1.119**

April 23, 2026

**Added**

* Added `prUrlTemplate` setting to point the footer PR badge at a custom code-review URL instead of github.com
* Added `CLAUDE_CODE_HIDE_CWD` environment variable to hide the working directory in the startup logo

**Changed**

* `/config` settings (theme, editor mode, verbose, etc.) now persist to `~/.claude/settings.json` and participate in project/local/policy override precedence
* `--from-pr` now accepts GitLab merge-request, Bitbucket pull-request, and GitHub Enterprise PR URLs
* `--print` mode now honors the agent's `tools:` and `disallowedTools:` frontmatter, matching interactive-mode behavior
* `--agent <name>` now honors the agent definition's `permissionMode` for built-in agents
* PowerShell tool commands can now be auto-approved in permission mode, matching Bash behavior
* Hooks: `PostToolUse` and `PostToolUseFailure` hook inputs now include `duration_ms` (tool execution time, excluding permission prompts and PreToolUse hooks)
* Subagent and SDK MCP server reconfiguration now connects servers in parallel instead of serially
* Plugins pinned by another plugin's version constraint now auto-update to the highest satisfying git tag
* Vim mode: Esc in INSERT no longer pulls a queued message back into the input; press Esc again to interrupt
* Slash command suggestions now highlight the characters that matched your query
* Slash command picker now wraps long descriptions onto a second line instead of truncating
* `owner/repo#N` shorthand links in output now use your git remote's host instead of always pointing at github.com
* Security: `blockedMarketplaces` now correctly enforces `hostPattern` and `pathPattern` entries
* OpenTelemetry: `tool_result` and `tool_decision` events now include `tool_use_id`; `tool_result` also includes `tool_input_size_bytes`
* Status line: stdin JSON now includes `effort.level` and `thinking.enabled`
* Tool search is now disabled by default on Vertex AI to avoid an unsupported beta header error (opt in with `ENABLE_TOOL_SEARCH`)
* Windows: removed false-positive "Windows requires 'cmd /c' wrapper" MCP config warning

**32 bug fixes**

* Fixed pasting CRLF content (Windows clipboards, Xcode console) inserting an extra blank line between every line
* Fixed multi-line paste losing newlines in terminals using kitty keyboard protocol sequences inside bracketed paste
* Fixed Glob and Grep tools disappearing on native macOS/Linux builds when the Bash tool is denied via permissions
* Fixed scrolling up in fullscreen mode snapping back to the bottom every time a tool finishes
* Fixed MCP HTTP connections failing with "Invalid OAuth error response" when servers returned non-JSON bodies for OAuth discovery requests
* Fixed Rewind overlay showing "(no prompt)" for messages with image attachments
* Fixed auto mode overriding plan mode with conflicting "Execute immediately" instructions
* Fixed async `PostToolUse` hooks that emit no response payload writing empty entries to the session transcript
* Fixed spinner staying on when a subagent task notification is orphaned in the queue
* Fixed `@`-file Tab completion replacing the entire prompt when used inside a slash command with an absolute path
* Fixed a stray `p` character appearing at the prompt on startup in macOS Terminal.app via Docker or SSH
* Fixed `${ENV_VAR}` placeholders in `headers` for HTTP/SSE/WebSocket MCP servers not being substituted before requests
* Fixed MCP OAuth client secret stored via `--client-secret` not being sent during token exchange for servers requiring `client_secret_post`
* Fixed `/skills` Enter key closing the dialog instead of pre-filling `/<skill-name>` in the prompt
* Fixed `/agents` detail view mislabeling built-in tools unavailable to subagents as "Unrecognized"
* Fixed MCP servers from plugins not spawning on Windows when the plugin cache was incomplete
* Fixed `/export` showing the current default model instead of the model the conversation actually used
* Fixed verbose output setting not persisting after restart
* Fixed `/usage` progress bars overlapping with their "Resets …" labels
* Fixed plugin MCP servers failing when `${user_config.*}` references an optional field left blank
* Fixed list items containing a sentence-final number wrapping the number onto its own line
* Fixed `/plan` and `/plan open` not acting on the existing plan when entering plan mode
* Fixed skills invoked before auto-compaction being re-executed against the next user message
* Fixed `/reload-plugins` and `/doctor` reporting load errors for disabled plugins
* Fixed Agent tool with `isolation: "worktree"` reusing stale worktrees from prior sessions
* Fixed disabled MCP servers appearing as "failed" in `/status`
* Fixed `TaskList` returning tasks in arbitrary filesystem order instead of sorted by ID
* Fixed spurious "GitHub API rate limit exceeded" hints when `gh` output contained PR titles mentioning "rate limit"
* Fixed SDK/bridge `read_file` not correctly enforcing size cap on growing files
* Fixed PR not linked to session when working in a git worktree
* Fixed `/doctor` warning about MCP server entries overridden by a higher-precedence scope
* \[VSCode] Fixed voice dictation's first recording producing nothing on macOS while the microphone permission prompt is showing

**2.1.118**

April 23, 2026

**Added**

* Added vim visual mode (`v`) and visual-line mode (`V`) with selection, operators, and visual feedback
* Added `DISABLE_UPDATES` env var to completely block all update paths including manual `claude update` — stricter than `DISABLE_AUTOUPDATER`
* Added a "Don't ask again" option to the auto mode opt-in prompt
* Added `claude plugin tag` to create release git tags for plugins with version validation

**Changed**

* Merged `/cost` and `/stats` into `/usage` — both remain as typing shortcuts that open the relevant tab
* Create and switch between named custom themes from `/theme`, or hand-edit JSON files in `~/.claude/themes/`; plugins can also ship themes via a `themes/` directory
* Hooks can now invoke MCP tools directly via `type: "mcp_tool"`
* WSL on Windows can now inherit Windows-side managed settings via the `wslInheritsWindowsSettings` policy key
* Auto mode: include `"$defaults"` in `autoMode.allow`, `autoMode.soft_deny`, or `autoMode.environment` to add custom rules alongside the built-in list instead of replacing it
* `--continue`/`--resume` now find sessions that added the current directory via `/add-dir`
* `/color` now syncs the session accent color to claude.ai/code when Remote Control is connected
* The `/model` picker now honors `ANTHROPIC_DEFAULT_*_MODEL_NAME`/`_DESCRIPTION` overrides when using a custom `ANTHROPIC_BASE_URL` gateway
* When auto-update skips a plugin due to another plugin's version constraint, the skip now appears in `/doctor` and the `/plugin` Errors tab

**21 bug fixes**

* Fixed `/mcp` menu hiding OAuth Authenticate/Re-authenticate actions for servers configured with `headersHelper`, and HTTP/SSE MCP servers with custom headers being stuck in "needs authentication" after a transient 401
* Fixed MCP servers whose OAuth token response omits `expires_in` requiring re-authentication every hour
* Fixed MCP step-up authorization silently refreshing instead of prompting for re-consent when the server's `insufficient_scope` 403 names a scope the current token already has
* Fixed an unhandled promise rejection when an MCP server's OAuth flow times out or is cancelled
* Fixed MCP OAuth refresh proceeding without its cross-process lock under contention
* Fixed macOS keychain race where a concurrent MCP token refresh could overwrite a freshly-refreshed OAuth token, causing unexpected "Please run /login" prompts
* Fixed OAuth token refresh failing when the server revokes a token before its local expiry time
* Fixed credential save crash on Linux/Windows corrupting `~/.claude/.credentials.json`
* Fixed `/login` having no effect in a session launched with `CLAUDE_CODE_OAUTH_TOKEN` — the env token is now cleared so disk credentials take effect
* Fixed unreadable text in the "new messages" scroll pill and `/plugin` badges
* Fixed plan acceptance dialog offering "auto mode" instead of "bypass permissions" when running with `--dangerously-skip-permissions`
* Fixed agent-type hooks failing with "Messages are required for agent hooks" when configured for events other than `Stop` or `SubagentStop`
* Fixed `prompt` hooks re-firing on tool calls made by an agent-hook verifier subagent
* Fixed `/fork` writing the full parent conversation to disk per fork — now writes a pointer and hydrates on read
* Fixed Alt+K / Alt+X / Alt+^ / Alt+\_ freezing keyboard input
* Fixed connecting to a remote session overwriting your local `model` setting in `~/.claude/settings.json`
* Fixed typeahead showing "No commands match" error when pasting file paths that start with `/`
* Fixed `plugin install` on an already-installed plugin not re-resolving a dependency installed at the wrong version
* Fixed unhandled errors from file watcher on invalid paths or fd exhaustion
* Fixed Remote Control sessions getting archived on transient CCR initialization blips during JWT refresh
* Fixed subagents resumed via `SendMessage` not restoring the explicit `cwd` they were spawned with

**2.1.117**

April 22, 2026

**Changed**

* Forked subagents can now be enabled on external builds by setting `CLAUDE_CODE_FORK_SUBAGENT=1`
* Agent frontmatter `mcpServers` are now loaded for main-thread agent sessions via `--agent`
* The `/resume` command now offers to summarize stale, large sessions before re-reading them, matching the existing `--resume` behavior
* Faster startup when both local and claude.ai MCP servers are configured (concurrent connect now default)
* `plugin install` on an already-installed plugin now installs any missing dependencies instead of stopping at "already installed"
* Plugin dependency errors now say "not installed" with an install hint, and `claude plugin marketplace add` now auto-resolves missing dependencies from configured marketplaces
* Managed-settings `blockedMarketplaces` and `strictKnownMarketplaces` are now enforced on plugin install, update, refresh, and autoupdate
* Advisor Tool (experimental): dialog now carries an "experimental" label, learn-more link, and startup notification when enabled; sessions no longer get stuck with "Advisor tool result content could not be processed" errors on every prompt and `/compact`
* The `cleanupPeriodDays` retention sweep now also covers `~/.claude/tasks/`, `~/.claude/shell-snapshots/`, and `~/.claude/backups/`
* OpenTelemetry: `user_prompt` events now include `command_name` and `command_source` for slash commands; `cost.usage`, `token.usage`, `api_request`, and `api_error` now include an `effort` attribute when the model supports effort levels. Custom/MCP command names are redacted unless `OTEL_LOG_TOOL_DETAILS=1` is set
* Native builds on macOS and Linux: the `Glob` and `Grep` tools are replaced by embedded `bfs` and `ugrep` available through the Bash tool — faster searches without a separate tool round-trip (Windows and npm-installed builds unchanged)
* Windows: cached `where.exe` executable lookups per process for faster subprocess launches
* Default effort for Pro/Max subscribers on Opus 4.6 and Sonnet 4.6 is now `high` (was `medium`)

**Improved**

* Improved `/model`: selections now persist across restarts even when the project pins a different model, and the startup header shows when the active model comes from a project or managed-settings pin

**14 bug fixes**

* Fixed Plain-CLI OAuth sessions dying with "Please run /login" when the access token expires mid-session — the token is now refreshed reactively on 401
* Fixed `WebFetch` hanging on very large HTML pages by truncating input before HTML-to-markdown conversion
* Fixed a crash when a proxy returns HTTP 204 No Content — now surfaces a clear error instead of a `TypeError`
* Fixed `/login` having no effect when launched with `CLAUDE_CODE_OAUTH_TOKEN` env var and that token expires
* Fixed prompt-input undo (`Ctrl+_`) doing nothing immediately after typing, and skipping a state on each undo step
* Fixed `NO_PROXY` not being respected for remote API requests when running under Bun
* Fixed rare spurious escape/return triggers when key names arrive as coalesced text over slow connections
* Fixed SDK `reload_plugins` reconnecting all user MCP servers serially
* Fixed Bedrock application-inference-profile requests failing with 400 when backed by Opus 4.7 with thinking disabled
* Fixed MCP `elicitation/create` requests auto-cancelling in print/SDK mode when the server finishes connecting mid-turn
* Fixed subagents running a different model than the main agent incorrectly flagging file reads with a malware warning
* Fixed idle re-render loop when background tasks are present, reducing memory growth on Linux
* \[VSCode] Fixed "Manage Plugins" panel breaking when multiple large marketplaces are configured
* Fixed Opus 4.7 sessions showing inflated `/context` percentages and autocompacting too early — Claude Code was computing against a 200K context window instead of Opus 4.7's native 1M

**2.1.116**

April 20, 2026

**Changed**

* `/resume` on large sessions is significantly faster (up to 67% on 40MB+ sessions) and handles sessions with many dead-fork entries more efficiently
* Faster MCP startup when multiple stdio servers are configured; `resources/templates/list` is now deferred to first `@`-mention
* Smoother fullscreen scrolling in VS Code, Cursor, and Windsurf terminals — `/terminal-setup` now configures the editor's scroll sensitivity
* Thinking spinner now shows progress inline ("still thinking", "thinking more", "almost done thinking"), replacing the separate hint row
* `/config` search now matches option values (e.g. searching "vim" finds the Editor mode setting)
* `/doctor` can now be opened while Claude is responding, without waiting for the current turn to finish
* `/reload-plugins` and background plugin auto-update now auto-install missing plugin dependencies from marketplaces you've already added
* Bash tool now surfaces a hint when `gh` commands hit GitHub's API rate limit, so agents can back off instead of retrying
* The Usage tab in Settings now shows your 5-hour and weekly usage immediately and no longer fails when the usage endpoint is rate-limited
* Agent frontmatter `hooks:` now fire when running as a main-thread agent via `--agent`
* Slash command menu now shows "No commands match" when your filter has zero results, instead of disappearing
* Security: sandbox auto-allow no longer bypasses the dangerous-path safety check for `rm`/`rmdir` targeting `/`, `$HOME`, or other critical system directories
* Claude Code and installer now use `https://downloads.claude.ai/claude-code-releases` instead of `https://storage.googleapis.com/claude-code-dist-86c565f3-f756-42ad-8dfa-d59b1c096819/claude-code-releases`

**12 bug fixes**

* Fixed Devanagari and other Indic scripts rendering with broken column alignment in the terminal UI
* Fixed Ctrl+- not triggering undo in terminals using the Kitty keyboard protocol (iTerm2, Ghostty, kitty, WezTerm, Windows Terminal)
* Fixed Cmd+Left/Right not jumping to line start/end in terminals that use the Kitty keyboard protocol (Warp fullscreen, kitty, Ghostty, WezTerm)
* Fixed Ctrl+Z hanging the terminal when Claude Code is launched via a wrapper process (e.g. `npx`, `bun run`)
* Fixed scrollback duplication in inline mode where resizing the terminal or large output bursts would repeat earlier conversation history
* Fixed modal search dialogs overflowing the screen at short terminal heights, hiding the search box and keyboard hints
* Fixed scattered blank cells and disappearing composer chrome in the VS Code integrated terminal during scrolling
* Fixed an intermittent API 400 error related to cache control TTL ordering that could occur when a parallel request completed during request setup
* Fixed `/branch` rejecting conversations with transcripts larger than 50MB
* Fixed `/resume` silently showing an empty conversation on large session files instead of reporting the load error
* Fixed `/plugin` Installed tab showing the same item twice when it appears under Needs attention or Favorites
* Fixed `/update` and `/tui` not working after entering a worktree mid-session

**2.1.114**

April 18, 2026

* Fixed a crash in the permission dialog when an agent teams teammate requested tool permission

**2.1.113**

April 17, 2026

**Added**

* Added `sandbox.network.deniedDomains` setting to block specific domains even when a broader `allowedDomains` wildcard would otherwise permit them

**Changed**

* Changed the CLI to spawn a native Claude Code binary (via a per-platform optional dependency) instead of bundled JavaScript
* Fullscreen mode: Shift+↑/↓ now scrolls the viewport when extending a selection past the visible edge
* `Ctrl+A` and `Ctrl+E` now move to the start/end of the current logical line in multiline input, matching readline behavior
* Windows: `Ctrl+Backspace` now deletes the previous word
* Long URLs in responses and bash output stay clickable when they wrap across lines (in terminals with OSC 8 hyperlinks)
* `/extra-usage` now works from Remote Control (mobile/web) clients
* Remote Control clients can now query `@`-file autocomplete suggestions
* Subagents that stall mid-stream now fail with a clear error after 10 minutes instead of hanging silently
* Bash tool: multi-line commands whose first line is a comment now show the full command in the transcript, closing a UI-spoofing vector
* Running `cd <current-directory> && git …` no longer triggers a permission prompt when the `cd` is a no-op
* Security: on macOS, `/private/{etc,var,tmp,home}` paths are now treated as dangerous removal targets under `Bash(rm:*)` allow rules
* Security: Bash deny rules now match commands wrapped in `env`/`sudo`/`watch`/`ionice`/`setsid` and similar exec wrappers
* Security: `Bash(find:*)` allow rules no longer auto-approve `find -exec`/`-delete`

**Improved**

* Improved `/loop`: pressing Esc now cancels pending wakeups, and wakeups display as "Claude resuming /loop wakeup" for clarity
* Improved `/ultrareview`: faster launch with parallelized checks, diffstat in the launch dialog, and animated launching state

**22 bug fixes**

* Fixed MCP concurrent-call timeout handling where a message for one tool call could silently disarm another call's watchdog
* Fixed Cmd-backspace / `Ctrl+U` to once again delete from the cursor to the start of the line
* Fixed markdown tables breaking when a cell contains an inline code span with a pipe character
* Fixed session recap auto-firing while composing unsent text in the prompt
* Fixed `/copy` "Full response" not aligning markdown table columns for pasting into GitHub, Notion, or Slack
* Fixed messages typed while viewing a running subagent being hidden from its transcript and misattributed to the parent AI
* Fixed Bash `dangerouslyDisableSandbox` running commands outside the sandbox without a permission prompt
* Fixed `/effort auto` confirmation — now says "Effort level set to max" to match the status bar label
* Fixed the "copied N chars" toast overcounting emoji and other multi-code-unit characters
* Fixed `/insights` crashing with `EBUSY` on Windows
* Fixed exit confirmation dialog mislabeling one-shot scheduled tasks as recurring — now shows a countdown
* Fixed slash/@ completion menu not sitting flush against the prompt border in fullscreen mode
* Fixed `CLAUDE_CODE_EXTRA_BODY` `output_config.effort` causing 400 errors on subagent calls to models that don't support effort and on Vertex AI
* Fixed prompt cursor disappearing when `NO_COLOR` is set
* Fixed `ToolSearch` ranking so pasted MCP tool names surface the actual tool instead of description-matching siblings
* Fixed compacting a resumed long-context session failing with "Extra usage is required for long context requests"
* Fixed `plugin install` succeeding when a dependency version conflicts with an already-installed plugin — now reports `range-conflict`
* Fixed "Refine with Ultraplan" not showing the remote session URL in the transcript
* Fixed SDK image content blocks that fail to process crashing the session — now degrade to a text placeholder
* Fixed Remote Control sessions not streaming subagent transcripts
* Fixed Remote Control sessions not being archived when Claude Code exits
* Fixed `thinking.type.enabled is not supported` 400 error when using Opus 4.7 via a Bedrock Application Inference Profile ARN

**2.1.112**

April 16, 2026

* Fixed "claude-opus-4-7 is temporarily unavailable" for auto mode

**2.1.111**

April 16, 2026

**Added**

* Added `xhigh` effort level for Opus 4.7, sitting between `high` and `max`. Available via `/effort`, `--effort`, and the model picker; other models fall back to `high`
* Added "Auto (match terminal)" theme option that matches your terminal's dark/light mode — select it from `/theme`
* Added `/less-permission-prompts` skill — scans transcripts for common read-only Bash and MCP tool calls and proposes a prioritized allowlist for `.claude/settings.json`
* Added `/ultrareview` for running comprehensive code review in the cloud using parallel multi-agent analysis and critique — invoke with no arguments to review your current branch, or `/ultrareview <PR#>` to fetch and review a specific GitHub PR
* Added `OTEL_LOG_RAW_API_BODIES` environment variable to emit full API request and response bodies as OpenTelemetry log events for debugging

**Changed**

* Claude Opus 4.7 xhigh is now available! Use /effort to tune speed vs. intelligence
* Auto mode is now available for Max subscribers when using Opus 4.7
* `/effort` now opens an interactive slider when called without arguments, with arrow-key navigation between levels and Enter to confirm
* Auto mode no longer requires `--enable-auto-mode`
* Windows: PowerShell tool is progressively rolling out. Opt in or out with `CLAUDE_CODE_USE_POWERSHELL_TOOL`. On Linux and macOS, enable with `CLAUDE_CODE_USE_POWERSHELL_TOOL=1` (requires `pwsh` on PATH)
* Read-only bash commands with glob patterns (e.g. `ls *.ts`) and commands starting with `cd <project-dir> &&` no longer trigger a permission prompt
* Suggest the closest matching subcommand when `claude <word>` is invoked with a near-miss typo (e.g. `claude udpate` → "Did you mean `claude update`?")
* Plan files are now named after your prompt (e.g. `fix-auth-race-snug-otter.md`) instead of purely random words
* `/skills` menu now supports sorting by estimated token count — press `t` to toggle
* `Ctrl+U` now clears the entire input buffer (previously: delete to start of line); press `Ctrl+Y` to restore
* `Ctrl+L` now forces a full screen redraw in addition to clearing the prompt input
* Transcript view footer now shows `[` (dump to scrollback) and `v` (open in editor) shortcuts
* The "+N lines" marker for truncated long pastes is now a full-width rule for easier scanning
* Headless `--output-format stream-json` now includes `plugin_errors` on the init event when plugins are demoted for unsatisfied dependencies
* Suppressed spurious decompression, network, and transient error messages that could appear in the TUI during normal operation
* Reverted the v2.1.110 cap on non-streaming fallback retries — it traded long waits for more outright failures during API overload
* Windows: `CLAUDE_ENV_FILE` and SessionStart hook environment files now apply (previously a no-op)
* Windows: permission rules with drive-letter paths are now correctly root-anchored, and paths differing only by drive-letter case are recognized as the same path

**Improved**

* Improved `/setup-vertex` and `/setup-bedrock` to show the actual `settings.json` path when `CLAUDE_CONFIG_DIR` is set, seed model candidates from existing pins on re-run, and offer a "with 1M context" option for supported models
* Improved plugin error handling: dependency errors now distinguish conflicting, invalid, and overly complex version requirements; fixed stale resolved versions after `plugin update`; `plugin install` now recovers from interrupted prior installs

**10 bug fixes**

* Fixed terminal display tearing (random characters, drifting input) in iTerm2 + tmux setups when terminal notifications are sent
* Fixed `@` file suggestions re-scanning the entire project on every turn in non-git working directories, and showing only config files in freshly-initialized git repos with no tracked files
* Fixed LSP diagnostics from before an edit appearing after it, causing the model to re-read files it just edited
* Fixed tab-completing `/resume` immediately resuming an arbitrary titled session instead of showing the session picker
* Fixed `/context` grid rendering with extra blank lines between rows
* Fixed `/clear` dropping the session name set by `/rename`, causing statusline output to lose `session_name`
* Fixed Claude calling a non-existent `commit` skill and showing "Unknown skill: commit" for users without a custom `/commit` command
* Fixed 429 rate-limit errors on Bedrock/Vertex/Foundry referencing status.claude.com (it only covers Anthropic-operated providers)
* Fixed feedback surveys appearing back-to-back after dismissing one
* Fixed bare URLs in bash/PowerShell/MCP tool output being unclickable when the terminal wraps them across lines

**2.1.110**

April 15, 2026

**Added**

* Added `/tui` command and `tui` setting — run `/tui fullscreen` to switch to flicker-free rendering in the same conversation
* Added push notification tool — Claude can send mobile push notifications when Remote Control and "Push when Claude decides" config are enabled
* Added `autoScrollEnabled` config to disable conversation auto-scroll in fullscreen mode
* Added option to show Claude's last response as commented context in the `Ctrl+G` external editor (enable via `/config`)

**Changed**

* Changed `Ctrl+O` to toggle between normal and verbose transcript only; focus view is now toggled separately with the new `/focus` command
* `--resume`/`--continue` now resurrects unexpired scheduled tasks
* `/context`, `/exit`, and `/reload-plugins` now work from Remote Control (mobile/web) clients
* Write tool now informs the model when you edit the proposed content in the IDE diff before accepting
* Bash tool now enforces the documented maximum timeout instead of accepting arbitrarily large values
* SDK/headless sessions now read `TRACEPARENT`/`TRACESTATE` from the environment for distributed trace linking
* Session recap is now enabled for users with telemetry disabled (Bedrock, Vertex, Foundry, `DISABLE_TELEMETRY`). Opt out via `/config` or `CLAUDE_CODE_ENABLE_AWAY_SUMMARY=0`.
* Hardened "Open in editor" actions against command injection from untrusted filenames

**Improved**

* Improved `/plugin` Installed tab — items needing attention and favorites appear at the top, disabled items are hidden behind a fold, and `f` favorites the selected item
* Improved `/doctor` to warn when an MCP server is defined in multiple config scopes with different endpoints

**19 bug fixes**

* Fixed MCP tool calls hanging indefinitely when the server connection drops mid-response on SSE/HTTP transports
* Fixed non-streaming fallback retries causing multi-minute hangs when the API is unreachable
* Fixed session recap, local slash-command output, and other system status lines not appearing in focus mode
* Fixed high CPU usage in fullscreen when text is selected while a tool is running
* Fixed plugin install not honoring dependencies declared in `plugin.json` when the marketplace entry omits them; `/plugin` install now lists auto-installed dependencies
* Fixed skills with `disable-model-invocation: true` failing when invoked via `/<skill>` mid-message
* Fixed `--resume` sometimes showing the first prompt instead of the `/rename` name for sessions still running or exited uncleanly
* Fixed queued messages briefly appearing twice during multi-tool-call turns
* Fixed session cleanup not removing the full session directory including subagent transcripts
* Fixed dropped keystrokes after the CLI relaunches (e.g. `/tui`, provider setup wizards)
* Fixed garbled startup rendering in macOS Terminal.app and other terminals that don't support synchronized output
* Fixed `PermissionRequest` hooks returning `updatedInput` not being re-checked against `permissions.deny` rules; `setMode:'bypassPermissions'` updates now respect `disableBypassPermissionsMode`
* Fixed `PreToolUse` hook `additionalContext` being dropped when the tool call fails
* Fixed stdio MCP servers that print stray non-JSON lines to stdout being disconnected on the first stray line (regression in 2.1.105)
* Fixed headless/SDK session auto-title firing an extra Haiku request when `CLAUDE_CODE_DISABLE_NONESSENTIAL_TRAFFIC` or `CLAUDE_CODE_DISABLE_TERMINAL_TITLE` is set
* Fixed potential excessive memory allocation when piped (non-TTY) Ink output contains a single very wide line
* Fixed `/skills` menu not scrolling when the list overflows the modal in fullscreen mode
* Fixed Remote Control sessions showing a generic error instead of prompting for re-login when the session is too old
* Fixed Remote Control session renames from claude.ai not persisting the title to the local CLI session

**2.1.109**

April 15, 2026

* Improved the extended-thinking indicator with a rotating progress hint

**2.1.108**

April 14, 2026

**Added**

* Added `ENABLE_PROMPT_CACHING_1H` env var to opt into 1-hour prompt cache TTL on API key, Bedrock, Vertex, and Foundry (`ENABLE_PROMPT_CACHING_1H_BEDROCK` is deprecated but still honored), and `FORCE_PROMPT_CACHING_5M` to force 5-minute TTL
* Added recap feature to provide context when returning to a session, configurable in `/config` and manually invocable with `/recap`; force with `CLAUDE_CODE_ENABLE_AWAY_SUMMARY` if telemetry disabled.
* Added "verbose" indicator when viewing the detailed transcript (`Ctrl+O`)
* Added a warning at startup when prompt caching is disabled via `DISABLE_PROMPT_CACHING*` environment variables

**Changed**

* The model can now discover and invoke built-in slash commands like `/init`, `/review`, and `/security-review` via the Skill tool
* `/undo` is now an alias for `/rewind`
* Reduced memory footprint for file reads, edits, and syntax highlighting by loading language grammars on demand

**Improved**

* Improved `/model` to warn before switching models mid-conversation, since the next response re-reads the full history uncached
* Improved `/resume` picker to default to sessions from the current directory; press `Ctrl+A` to show all projects
* Improved error messages: server rate limits are now distinguished from plan usage limits; 5xx/529 errors show a link to status.claude.com; unknown slash commands suggest the closest match

**14 bug fixes**

* Fixed paste not working in the `/login` code prompt (regression in 2.1.105)
* Fixed subscribers who set `DISABLE_TELEMETRY` falling back to 5-minute prompt cache TTL instead of 1 hour
* Fixed Agent tool prompting for permission in auto mode when the safety classifier's transcript exceeded its context window
* Fixed Bash tool producing no output when `CLAUDE_ENV_FILE` (e.g. `~/.zprofile`) ends with a `#` comment line
* Fixed `claude --resume <session-id>` losing the session's custom name and color set via `/rename`
* Fixed session titles showing placeholder example text when the first message is a short greeting
* Fixed terminal escape codes appearing as garbage text in the prompt input after `--teleport`
* Fixed `/feedback` retry: pressing Enter to resubmit after a failure now works without first editing the description
* Fixed `--teleport` and `--resume <id>` precondition errors (e.g. dirty git tree, session not found) exiting silently instead of showing the error message
* Fixed Remote Control session titles set in the web UI being overwritten by auto-generated titles after the third message
* Fixed `--resume` truncating sessions when the transcript contained a self-referencing message
* Fixed transcript write failures (e.g., disk full) being silently dropped instead of being logged
* Fixed diacritical marks (accents, umlauts, cedillas) being dropped from responses when the `language` setting is configured
* Fixed policy-managed plugins never auto-updating when running from a different project than where they were first installed

**2.1.107**

April 14, 2026

* Show thinking hints sooner during long operations

**2.1.105**

April 13, 2026

**Added**

* Added `path` parameter to the `EnterWorktree` tool to switch into an existing worktree of the current repository
* Added PreCompact hook support: hooks can now block compaction by exiting with code 2 or returning `{"decision":"block"}`
* Added background monitor support for plugins via a top-level `monitors` manifest key that auto-arms at session start or on skill invoke

**Changed**

* `/proactive` is now an alias for `/loop`

**9 improvements**

* Improved stalled API stream handling: streams now abort after 5 minutes of no data and retry non-streaming instead of hanging indefinitely
* Improved network error messages: connection errors now show a retry message immediately instead of a silent spinner
* Improved file write display: long single-line writes (e.g. minified JSON) are now truncated in the UI instead of paginating across many screens
* Improved `/doctor` layout with status icons; press `f` to have Claude fix reported issues
* Improved `/config` labels and descriptions for clarity
* Improved skill description handling: raised the listing cap from 250 to 1,536 characters and added a startup warning when descriptions are truncated
* Improved `WebFetch` to strip `<style>` and `<script>` contents from fetched pages so CSS-heavy pages no longer exhaust the content budget before reaching actual text
* Improved stale agent worktree cleanup to remove worktrees whose PR was squash-merged instead of keeping them indefinitely
* Improved MCP large-output truncation prompt to give format-specific recipes (e.g. `jq` for JSON, computed Read chunk sizes for text)

**24 bug fixes**

* Fixed images attached to queued messages (sent while Claude is working) being dropped
* Fixed screen going blank when the prompt input wraps to a second line in long conversations
* Fixed leading whitespace getting copied when selecting multi-line assistant responses in fullscreen mode
* Fixed leading whitespace being trimmed from assistant messages, breaking ASCII art and indented diagrams
* Fixed garbled bash output when commands print clickable file links (e.g. Python `rich`/`loguru` logging)
* Fixed alt+enter not inserting a newline in terminals using ESC-prefix alt encoding, and Ctrl+J not inserting a newline (regression in 2.1.100)
* Fixed duplicate "Creating worktree" text in EnterWorktree/ExitWorktree tool display
* Fixed queued user prompts disappearing from focus mode
* Fixed one-shot scheduled tasks re-firing repeatedly when the file watcher missed the post-fire cleanup
* Fixed inbound channel notifications being silently dropped after the first message for Team/Enterprise users
* Fixed marketplace plugins with `package.json` and lockfile not having dependencies installed automatically after install/update
* Fixed marketplace auto-update leaving the official marketplace in a broken state when a plugin process holds files open during the update
* Fixed "Resume this session with..." hint not printing on exit after `/resume`, `--worktree`, or `/branch`
* Fixed feedback survey shortcut keys firing when typed at the end of a longer prompt
* Fixed stdio MCP server emitting malformed (non-JSON) output hanging the session instead of failing fast with "Connection closed"
* Fixed MCP tools missing on the first turn of headless/remote-trigger sessions when MCP servers connect asynchronously
* Fixed `/model` picker on AWS Bedrock in non-US regions persisting invalid `us.*` model IDs to `settings.json` when inference profile discovery is still in-flight
* Fixed 429 rate-limit errors showing a raw JSON dump instead of a clean message for API-key, Bedrock, and Vertex users
* Fixed crash on resume when session contains malformed text blocks
* Fixed `/help` dropping the tab bar, Shortcuts heading, and footer at short terminal heights
* Fixed malformed keybinding entry values in `keybindings.json` being silently loaded instead of rejected with a clear error
* Fixed `CLAUDE_CODE_DISABLE_NONESSENTIAL_TRAFFIC` in one project's settings permanently disabling usage metrics for all projects on the machine
* Fixed washed-out 16-color palette when using Ghostty, Kitty, Alacritty, WezTerm, foot, rio, or Contour over SSH/mosh
* Fixed Bash tool suggesting `acceptEdits` permission mode when exiting plan mode would downgrade from a higher permission level

**2.1.101**

April 10, 2026

**Added**

* Added `/team-onboarding` command to generate a teammate ramp-up guide from your local Claude Code usage
* Added OS CA certificate store trust by default, so enterprise TLS proxies work without extra setup (set `CLAUDE_CODE_CERT_STORE=bundled` to use only bundled CAs)

**Changed**

* `/ultraplan` and other remote-session features now auto-create a default cloud environment instead of requiring web setup first

**12 improvements**

* Improved brief mode to retry once when Claude responds with plain text instead of a structured message
* Improved focus mode: Claude now writes more self-contained summaries since it knows you only see its final message
* Improved tool-not-available errors to explain why and how to proceed when the model calls a tool that exists but isn't available in the current context
* Improved rate-limit retry messages to show which limit was hit and when it resets instead of an opaque seconds countdown
* Improved refusal error messages to include the API-provided explanation when available
* Improved `claude -p --resume <name>` to accept session titles set via `/rename` or `--name`
* Improved settings resilience: an unrecognized hook event name in `settings.json` no longer causes the entire file to be ignored
* Improved plugin hooks from plugins force-enabled by managed settings to run when `allowManagedHooksOnly` is set
* Improved `/plugin` and `claude plugin update` to show a warning when the marketplace could not be refreshed, instead of silently reporting a stale version
* Improved plan mode to hide the "Refine with Ultraplan" option when the user's org or auth setup can't reach Claude Code on the web
* Improved beta tracing to honor `OTEL_LOG_USER_PROMPTS`, `OTEL_LOG_TOOL_DETAILS`, and `OTEL_LOG_TOOL_CONTENT`; sensitive span attributes are no longer emitted unless opted in
* Improved SDK `query()` to clean up subprocess and temp files when consumers `break` from `for await` or use `await using`

**31 bug fixes**

* Fixed a command injection vulnerability in the POSIX `which` fallback used by LSP binary detection
* Fixed a memory leak where long sessions retained dozens of historical copies of the message list in the virtual scroller
* Fixed `--resume`/`--continue` losing conversation context on large sessions when the loader anchored on a dead-end branch instead of the live conversation
* Fixed `--resume` chain recovery bridging into an unrelated subagent conversation when a subagent message landed near a main-chain write gap
* Fixed a crash on `--resume` when a persisted Edit/Write tool result was missing its `file_path`
* Fixed a hardcoded 5-minute request timeout that aborted slow backends (local LLMs, extended thinking, slow gateways) regardless of `API_TIMEOUT_MS`
* Fixed `permissions.deny` rules not overriding a PreToolUse hook's `permissionDecision: "ask"` — previously the hook could downgrade a deny into a prompt
* Fixed `--setting-sources` without `user` causing background cleanup to ignore `cleanupPeriodDays` and delete conversation history older than 30 days
* Fixed Bedrock SigV4 authentication failing with 403 when `ANTHROPIC_AUTH_TOKEN`, `apiKeyHelper`, or `ANTHROPIC_CUSTOM_HEADERS` set an Authorization header
* Fixed `claude -w <name>` failing with "already exists" after a previous session's worktree cleanup left a stale directory
* Fixed subagents not inheriting MCP tools from dynamically-injected servers
* Fixed sub-agents running in isolated worktrees being denied Read/Edit access to files inside their own worktree
* Fixed sandboxed Bash commands failing with `mktemp: No such file or directory` after a fresh boot
* Fixed `claude mcp serve` tool calls failing with "Tool execution failed" in MCP clients that validate `outputSchema`
* Fixed `RemoteTrigger` tool's `run` action sending an empty body and being rejected by the server
* Fixed several `/resume` picker issues: narrow default view hiding sessions from other projects, unreachable preview on Windows Terminal, incorrect cwd in worktrees, session-not-found errors not surfacing in stderr, terminal title not being set, and resume hint overlapping the prompt input
* Fixed Grep tool ENOENT when the embedded ripgrep binary path becomes stale (VS Code extension auto-update, macOS App Translocation); now falls back to system `rg` and self-heals mid-session
* Fixed `/btw` writing a copy of the entire conversation to disk on every use
* Fixed `/context` Free space and Messages breakdown disagreeing with the header percentage
* Fixed several plugin issues: slash commands resolving to the wrong plugin with duplicate `name:` frontmatter, `/plugin update` failing with `ENAMETOOLONG`, Discover showing already-installed plugins, directory-source plugins loading from a stale version cache, and skills not honoring `context: fork` and `agent` frontmatter fields
* Fixed the `/mcp` menu offering OAuth-specific actions for MCP servers configured with `headersHelper`; Reconnect is now offered instead to re-invoke the helper script
* Fixed `ctrl+]`, `ctrl+\`, and `ctrl+^` keybindings not firing in terminals that send raw C0 control bytes (Terminal.app, default iTerm2, xterm)
* Fixed `/login` OAuth URL rendering with padding that prevented clean mouse selection
* Fixed rendering issues: flicker in non-fullscreen mode when content above the visible area changed, terminal scrollback being wiped during long sessions in non-fullscreen mode, and mouse-scroll escape sequences occasionally leaking into the prompt as text
* Fixed crash when `settings.json` env values are numbers instead of strings
* Fixed in-app settings writes (e.g. `/add-dir --remember`, `/config`) not refreshing the in-memory snapshot, preventing removed directories from being revoked mid-session
* Fixed custom keybindings (`~/.claude/keybindings.json`) not loading on Bedrock, Vertex, and other third-party providers
* Fixed `claude --continue -p` not correctly continuing sessions created by `-p` or the SDK
* Fixed several Remote Control issues: worktrees removed on session crash, connection failures not persisting in the transcript, spurious "Disconnected" indicator in brief mode for local sessions, and `/remote-control` failing over SSH when only `CLAUDE_CODE_ORGANIZATION_UUID` is set
* Fixed `/insights` sometimes omitting the report file link from its response
* \[VSCode] Fixed the file attachment below the chat input not clearing when the last editor tab is closed

**2.1.98**

April 9, 2026

**Added**

* Added interactive Google Vertex AI setup wizard accessible from the login screen when selecting "3rd-party platform", guiding you through GCP authentication, project and region configuration, credential verification, and model pinning
* Added `CLAUDE_CODE_PERFORCE_MODE` env var: when set, Edit/Write/NotebookEdit fail on read-only files with a `p4 edit` hint instead of silently overwriting them
* Added Monitor tool for streaming events from background scripts
* Added subprocess sandboxing with PID namespace isolation on Linux when `CLAUDE_CODE_SUBPROCESS_ENV_SCRUB` is set, and `CLAUDE_CODE_SCRIPT_CAPS` env var to limit per-session script invocations
* Added `--exclude-dynamic-system-prompt-sections` flag to print mode for improved cross-user prompt caching
* Added `workspace.git_worktree` to the status line JSON input, set whenever the current directory is inside a linked git worktree
* Added W3C `TRACEPARENT` env var to Bash tool subprocesses when OTEL tracing is enabled, so child-process spans correctly parent to Claude Code's trace tree

**Changed**

* LSP: Claude Code now identifies itself to language servers via `clientInfo` in the initialize request
* Updated the `/claude-api` skill to cover Managed Agents alongside Claude API
* Dropped `/compact` hints when `DISABLE_COMPACT` is set.

**9 improvements**

* Improved `/resume` filter hint labels and added project/worktree/branch names in the filter indicator
* Improved footer indicators (Focus, notifications) to stay on the mode-indicator row instead of wrapping at narrow terminal widths
* Improved `/agents` with a tabbed layout: a Running tab shows live subagents, and the Library tab adds Run agent and View running instance actions
* Improved `/reload-plugins` to pick up plugin-provided skills without requiring a restart
* Improved Accept Edits mode to auto-approve filesystem commands prefixed with safe env vars or process wrappers
* Improved Vim mode: `j`/`k` in NORMAL mode now navigate history and select the footer pill at the input boundary
* Improved hook errors in the transcript to include the first line of stderr for self-diagnosis without `--debug`
* Improved OTEL tracing: interaction spans now correctly wrap full turns under concurrent SDK calls, and headless turns end spans per-turn
* Improved transcript entries to carry final token usage instead of streaming placeholders

**38 bug fixes**

* Fixed a Bash tool permission bypass where a backslash-escaped flag could be auto-allowed as read-only and lead to arbitrary code execution
* Fixed compound Bash commands bypassing forced permission prompts for safety checks and explicit ask rules in auto and bypass-permissions modes
* Fixed read-only commands with env-var prefixes not prompting unless the var is known-safe (`LANG`, `TZ`, `NO_COLOR`, etc.)
* Fixed redirects to `/dev/tcp/...` or `/dev/udp/...` not prompting instead of auto-allowing
* Fixed stalled streaming responses timing out instead of falling back to non-streaming mode
* Fixed 429 retries burning all attempts in \~13s when the server returns a small `Retry-After` — exponential backoff now applies as a minimum
* Fixed MCP OAuth `oauth.authServerMetadataUrl` config override not being honored on token refresh after restart, affecting ADFS and similar IdPs
* Fixed capital letters being dropped to lowercase on xterm and VS Code integrated terminal when the kitty keyboard protocol is active
* Fixed macOS text replacements deleting the trigger word instead of inserting the substitution
* Fixed `--dangerously-skip-permissions` being silently downgraded to accept-edits mode after approving a write to a protected path via Bash
* Fixed managed-settings allow rules remaining active after an admin removed them, until process restart
* Fixed `permissions.additionalDirectories` changes not applying mid-session — removed directories lose access immediately and added ones work without restart
* Fixed removing a directory from `additionalDirectories` revoking access to the same directory passed via `--add-dir`
* Fixed `Bash(cmd:*)` and `Bash(git commit *)` wildcard permission rules failing to match commands with extra spaces or tabs
* Fixed `Bash(...)` deny rules being downgraded to a prompt for piped commands that mix `cd` with other segments
* Fixed false Bash permission prompts for `cut -d /`, `paste -d /`, `column -s /`, `awk '{print $1}' file`, and filenames containing `%`
* Fixed permission rules with names matching JavaScript prototype properties (e.g. `toString`) causing `settings.json` to be silently ignored
* Fixed agent team members not inheriting the leader's permission mode when using `--dangerously-skip-permissions`
* Fixed a crash in fullscreen mode when hovering over MCP tool results
* Fixed copying wrapped URLs in fullscreen mode inserting spaces at line breaks
* Fixed file-edit diffs disappearing from the UI on `--resume` when the edited file was larger than 10KB
* Fixed several `/resume` picker issues: `--resume <name>` opening uneditable, filter reload wiping search state, empty list swallowing arrow keys, cross-project staleness, and transient task-status text replacing conversation summaries
* Fixed `/export` not honoring absolute paths and `~`, and silently rewriting user-supplied extensions to `.txt`
* Fixed `/effort max` being denied for unknown or future model IDs
* Fixed slash command picker breaking when a plugin's frontmatter `name` is a YAML boolean keyword
* Fixed rate-limit upsell text being hidden after message remounts
* Fixed MCP tools with `_meta["anthropic/maxResultSizeChars"]` not bypassing the token-based persist layer
* Fixed voice mode leaking dozens of space characters into the input when re-holding the push-to-talk key while the previous transcript is still processing
* Fixed `DISABLE_AUTOUPDATER` not fully suppressing the npm registry version check and symlink modification on npm-based installs
* Fixed a memory leak where Remote Control permission handler entries were retained for the lifetime of the session
* Fixed background subagents that fail with an error not reporting partial progress to the parent agent
* Fixed prompt-type Stop/SubagentStop hooks failing on long sessions, and hook evaluator API errors showing "JSON validation failed" instead of the real message
* Fixed feedback survey rendering when dismissed
* Fixed Bash `grep -f FILE` / `rg -f FILE` not prompting when reading a pattern file outside the working directory
* Fixed stale subagent worktree cleanup removing worktrees that contain untracked files
* Fixed `sandbox.network.allowMachLookup` not taking effect on macOS
* \[VSCode] Fixed false-positive "requires git-bash" error on Windows when `CLAUDE_CODE_GIT_BASH_PATH` is set or Git is installed at a default location
* Fixed `CLAUDE_CODE_MAX_CONTEXT_TOKENS` to honor `DISABLE_COMPACT` when it is set.

**2.1.97**

April 8, 2026

**Added**

* Added focus view toggle (`Ctrl+O`) in `NO_FLICKER` mode showing prompt, one-line tool summary with edit diffstats, and final response
* Added `refreshInterval` status line setting to re-run the status line command every N seconds
* Added `workspace.git_worktree` to the status line JSON input, set when the current directory is inside a linked git worktree
* Added `● N running` indicator in `/agents` next to agent types with live subagent instances
* Added syntax highlighting for Cedar policy files (`.cedar`, `.cedarpolicy`)

**Changed**

* Updated `/claude-api` skill to cover Managed Agents alongside the Claude API

**12 improvements**

* Improved Accept Edits mode to auto-approve filesystem commands prefixed with safe env vars or process wrappers (e.g. `LANG=C rm foo`, `timeout 5 mkdir out`)
* Improved auto mode and bypass-permissions mode to auto-approve sandbox network access prompts
* Improved sandbox: `sandbox.network.allowMachLookup` now takes effect on macOS
* Improved image handling: pasted and attached images are now compressed to the same token budget as images read via the Read tool
* Improved slash command and `@`-mention completion to trigger after CJK sentence punctuation, so Japanese/Chinese input no longer requires a space before `/` or `@`
* Improved Bridge sessions to show the local git repo, branch, and working directory on the claude.ai session card
* Improved footer layout: indicators (Focus, notifications) now stay on the mode-indicator row instead of wrapping below
* Improved context-low warning to show as a transient footer notification instead of a persistent row
* Improved markdown blockquotes to show a continuous left bar across wrapped lines
* Improved session transcript size by skipping empty hook entries and capping stored pre-edit file copies
* Improved transcript accuracy: per-block entries now carry the final token usage instead of the streaming placeholder
* Improved Bash tool OTEL tracing: subprocesses now inherit a W3C `TRACEPARENT` env var when tracing is enabled

**28 bug fixes**

* Fixed `--dangerously-skip-permissions` being silently downgraded to accept-edits mode after approving a write to a protected path
* Fixed and hardened Bash tool permissions, tightening checks around env-var prefixes and network redirects, and reducing false prompts on common commands
* Fixed permission rules with names matching JavaScript prototype properties (e.g. `toString`) causing `settings.json` to be silently ignored
* Fixed managed-settings allow rules remaining active after an admin removed them until process restart
* Fixed `permissions.additionalDirectories` changes in settings not applying mid-session
* Fixed removing a directory from `settings.permissions.additionalDirectories` revoking access to the same directory passed via `--add-dir`
* Fixed MCP HTTP/SSE connections accumulating \~50 MB/hr of unreleased buffers when servers reconnect
* Fixed MCP OAuth `oauth.authServerMetadataUrl` not being honored on token refresh after restart, fixing ADFS and similar IdPs
* Fixed 429 retries burning all attempts in \~13 seconds when the server returns a small `Retry-After` — exponential backoff now applies as a minimum
* Fixed rate-limit upgrade options disappearing after context compaction
* Fixed several `/resume` picker issues: `--resume <name>` opening uneditable, Ctrl+A reload wiping search, empty list swallowing navigation, task-status text replacing conversation summary, and cross-project staleness
* Fixed file-edit diffs disappearing on `--resume` when the edited file was larger than 10KB
* Fixed `--resume` cache misses and lost mid-turn input from attachment messages not being saved to the transcript
* Fixed messages typed while Claude is working not being persisted to the transcript
* Fixed prompt-type `Stop`/`SubagentStop` hooks failing on long sessions, and hook evaluator API errors displaying "JSON validation failed" instead of the actual message
* Fixed subagents with worktree isolation or `cwd:` override leaking their working directory back to the parent session's Bash tool
* Fixed compaction writing duplicate multi-MB subagent transcript files on prompt-too-long retries
* Fixed `claude plugin update` reporting "already at the latest version" for git-based marketplace plugins when the remote had newer commits
* Fixed slash command picker breaking when a plugin's frontmatter `name` is a YAML boolean keyword
* Fixed copying wrapped URLs in `NO_FLICKER` mode inserting spaces at line breaks
* Fixed scroll rendering artifacts in `NO_FLICKER` mode when running inside zellij
* Fixed a crash in `NO_FLICKER` mode when hovering over MCP tool results
* Fixed a `NO_FLICKER` mode memory leak where API retries left stale streaming state
* Fixed slow mouse-wheel scrolling in `NO_FLICKER` mode on Windows Terminal
* Fixed custom status line not displaying in `NO_FLICKER` mode on terminals shorter than 24 rows
* Fixed Shift+Enter and Alt/Cmd+arrow shortcuts not working in Warp with `NO_FLICKER` mode
* Fixed Korean/Japanese/Unicode text becoming garbled when copied in no-flicker mode on Windows
* Fixed Bedrock SigV4 authentication failing when `AWS_BEARER_TOKEN_BEDROCK` or `ANTHROPIC_BEDROCK_BASE_URL` are set to empty strings (as GitHub Actions does for unset inputs)

**2.1.96**

April 8, 2026

* Fixed Bedrock requests failing with `403 "Authorization header is missing"` when using `AWS_BEARER_TOKEN_BEDROCK` or `CLAUDE_CODE_SKIP_BEDROCK_AUTH` (regression in 2.1.94)

**2.1.94**

April 7, 2026

**Added**

* Added support for Amazon Bedrock powered by Mantle, set `CLAUDE_CODE_USE_MANTLE=1`
* Added compact `Slacked #channel` header with a clickable channel link for Slack MCP send-message tool calls
* Added `keep-coding-instructions` frontmatter field support for plugin output styles
* Added `hookSpecificOutput.sessionTitle` to `UserPromptSubmit` hooks for setting the session title
* \[VSCode] Added a warning banner when `settings.json` files fail to parse, so users know their permission rules are not being applied

**Changed**

* Changed default effort level from medium to high for API-key, Bedrock/Vertex/Foundry, Team, and Enterprise users (control this with `/effort`)
* Plugin skills declared via `"skills": ["./"]` now use the skill's frontmatter `name` for the invocation name instead of the directory basename, giving a stable name across install methods
* \[VSCode] Reduced cold-open subprocess work on starting a session

**Improved**

* Improved `--resume` to resume sessions from other worktrees of the same repo directly instead of printing a `cd` command

**16 bug fixes**

* Fixed agents appearing stuck after a 429 rate-limit response with a long Retry-After header — the error now surfaces immediately instead of silently waiting
* Fixed Console login on macOS silently failing with "Not logged in" when the login keychain is locked or its password is out of sync — the error is now surfaced and `claude doctor` diagnoses the fix
* Fixed plugin skill hooks defined in YAML frontmatter being silently ignored
* Fixed plugin hooks failing with "No such file or directory" when `CLAUDE_PLUGIN_ROOT` was not set
* Fixed `${CLAUDE_PLUGIN_ROOT}` resolving to the marketplace source directory instead of the installed cache for local-marketplace plugins on startup
* Fixed scrollback showing the same diff repeated and blank pages in long-running sessions
* Fixed multiline user prompts in the transcript indenting wrapped lines under the `❯` caret instead of under the text
* Fixed Shift+Space inserting the literal word "space" instead of a space character in search inputs
* Fixed hyperlinks opening two browser tabs when clicked inside tmux running in an xterm.js-based terminal (VS Code, Hyper, Tabby)
* Fixed an alt-screen rendering bug where content height changes mid-scroll could leave compounding ghost lines
* Fixed `FORCE_HYPERLINK` environment variable being ignored when set via `settings.json` `env`
* Fixed native terminal cursor not tracking the selected tab in dialogs, so screen readers and magnifiers can follow tab navigation
* Fixed Bedrock invocation of Sonnet 3.5 v2 by using the `us.` inference profile ID
* Fixed SDK/print mode not preserving the partial assistant response in conversation history when interrupted mid-stream
* Fixed CJK and other multibyte text being corrupted with U+FFFD in stream-json input/output when chunk boundaries split a UTF-8 sequence
* \[VSCode] Fixed dropdown menus selecting the wrong item when the mouse was over the list while typing or using arrow keys

**2.1.92**

April 4, 2026

**Added**

* Added `forceRemoteSettingsRefresh` policy setting: when set, the CLI blocks startup until remote managed settings are freshly fetched, and exits if the fetch fails (fail-closed)
* Added interactive Bedrock setup wizard accessible from the login screen when selecting "3rd-party platform" — guides you through AWS authentication, region configuration, credential verification, and model pinning
* Added per-model and cache-hit breakdown to `/cost` for subscription users

**Changed**

* `/release-notes` is now an interactive version picker
* Remote Control session names now use your hostname as the default prefix (e.g. `myhost-graceful-unicorn`), overridable with `--remote-control-session-name-prefix`
* Pro users now see a footer hint when returning to a session after the prompt cache has expired, showing roughly how many tokens the next turn will send uncached
* Removed `/tag` command
* Removed `/vim` command (toggle vim mode via `/config` → Editor mode)
* Linux sandbox now ships the `apply-seccomp` helper in both npm and native builds, restoring unix-socket blocking for sandboxed commands

**Improved**

* Improved Write tool diff computation speed for large files (60% faster on files with tabs/`&`/`$`)

**11 bug fixes**

* Fixed subagent spawning permanently failing with "Could not determine pane count" after tmux windows are killed or renumbered during a long-running session
* Fixed prompt-type Stop hooks incorrectly failing when the small fast model returns `ok:false`, and restored `preventContinuation:true` semantics for non-Stop prompt-type hooks
* Fixed tool input validation failures when streaming emits array/object fields as JSON-encoded strings
* Fixed an API 400 error that could occur when extended thinking produced a whitespace-only text block alongside real content
* Fixed accidental feedback survey submissions from auto-pilot keypresses and consecutive-prompt digit collisions
* Fixed misleading "esc to interrupt" hint appearing alongside "esc to clear" when a text selection exists in fullscreen mode during processing
* Fixed Homebrew install update prompts to use the cask's release channel (`claude-code` → stable, `claude-code@latest` → latest)
* Fixed `ctrl+e` jumping to the end of the next line when already at end of line in multiline prompts
* Fixed an issue where the same message could appear at two positions when scrolling up in fullscreen mode (iTerm2, Ghostty, and other terminals with DEC 2026 support)
* Fixed idle-return "/clear to save X tokens" hint showing cumulative session tokens instead of current context size
* Fixed plugin MCP servers stuck "connecting" on session start when they duplicate a claude.ai connector that is unauthenticated

**2.1.91**

April 2, 2026

**Added**

* Added MCP tool result persistence override via `_meta["anthropic/maxResultSizeChars"]` annotation (up to 500K), allowing larger results like DB schemas to pass through without truncation
* Added `disableSkillShellExecution` setting to disable inline shell execution in skills, custom slash commands, and plugin commands
* Added support for multi-line prompts in `claude-cli://open?q=` deep links (encoded newlines `%0A` no longer rejected)

**Changed**

* Plugins can now ship executables under `bin/` and invoke them as bare commands from the Bash tool
* `/feedback` now explains why it's unavailable instead of disappearing from the slash menu
* Edit tool now uses shorter `old_string` anchors, reducing output tokens

**Improved**

* Improved `/claude-api` skill guidance for agent design patterns including tool surface decisions, context management, and caching strategy
* Improved performance: faster `stripAnsi` on Bun by routing through `Bun.stripANSI`

**5 bug fixes**

* Fixed transcript chain breaks on `--resume` that could lose conversation history when async transcript writes fail silently
* Fixed `cmd+delete` not deleting to start of line on iTerm2, kitty, WezTerm, Ghostty, and Windows Terminal
* Fixed plan mode in remote sessions losing track of the plan file after a container restart, which caused permission prompts on plan edits and an empty plan-approval modal
* Fixed JSON schema validation for `permissions.defaultMode: "auto"` in settings.json
* Fixed Windows version cleanup not protecting the active version's rollback copy

**2.1.90**

April 1, 2026

**Added**

* Added `/powerup` — interactive lessons teaching Claude Code features with animated demos
* Added `CLAUDE_CODE_PLUGIN_KEEP_MARKETPLACE_ON_FAILURE` env var to keep the existing marketplace cache when `git pull` fails, useful in offline environments
* Added `.husky` to protected directories (acceptEdits mode)

**Changed**

* Hardened PowerShell tool permission checks: fixed trailing `&` background job bypass, `-ErrorAction Break` debugger hang, archive-extraction TOCTOU, and parse-fail fallback deny-rule degradation
* Changed `--resume` picker to no longer show sessions created by `claude -p` or SDK invocations
* Removed `Get-DnsClientCache` and `ipconfig /displaydns` from auto-allow (DNS cache privacy)

**Improved**

* Improved performance: eliminated per-turn JSON.stringify of MCP tool schemas on cache-key lookup
* Improved performance: SSE transport now handles large streamed frames in linear time (was quadratic)
* Improved performance: SDK sessions with long conversations no longer slow down quadratically on transcript writes
* Improved `/resume` all-projects view to load project sessions in parallel, improving load times for users with many projects

**9 bug fixes**

* Fixed an infinite loop where the rate-limit options dialog would repeatedly auto-open after hitting your usage limit, eventually crashing the session
* Fixed `--resume` causing a full prompt-cache miss on the first request for users with deferred tools, MCP servers, or custom agents (regression since v2.1.69)
* Fixed `Edit`/`Write` failing with "File content has changed" when a PostToolUse format-on-save hook rewrites the file between consecutive edits
* Fixed `PreToolUse` hooks that emit JSON to stdout and exit with code 2 not correctly blocking the tool call
* Fixed collapsed search/read summary badge appearing multiple times in fullscreen scrollback when a CLAUDE.md file auto-loads during a tool call
* Fixed auto mode not respecting explicit user boundaries ("don't push", "wait for X before Y") even when the action would otherwise be allowed
* Fixed click-to-expand hover text being nearly invisible on light terminal themes
* Fixed UI crash when malformed tool input reached the permission dialog
* Fixed headers disappearing when scrolling `/model`, `/config`, and other selection screens

**2.1.89**

April 1, 2026

**Added**

* Added `"defer"` permission decision to `PreToolUse` hooks — headless sessions can pause at a tool call and resume with `-p --resume` to have the hook re-evaluate
* Added `CLAUDE_CODE_NO_FLICKER=1` environment variable to opt into flicker-free alt-screen rendering with virtualized scrollback
* Added `PermissionDenied` hook that fires after auto mode classifier denials — return `{retry: true}` to tell the model it can retry
* Added named subagents to `@` mention typeahead suggestions
* Added `MCP_CONNECTION_NONBLOCKING=true` for `-p` mode to skip the MCP connection wait entirely, and bounded `--mcp-config` server connections at 5s instead of blocking on the slowest server

**Changed**

* Auto mode: denied commands now show a notification and appear in `/permissions` → Recent tab where you can retry with `r`
* Changed `Edit` to work on files viewed via `Bash` with `sed -n` or `cat`, without requiring a separate `Read` call first
* Changed hook output over 10,000 characters to be saved to disk with a file path + a 2,000-character preview instead of being injected directly into context
* Changed `cleanupPeriodDays: 0` in settings.json to be rejected with a validation error — it previously silently disabled transcript persistence
* Changed thinking summaries to no longer be generated by default in interactive sessions — set `showThinkingSummaries: true` in settings.json to restore
* Documented `TaskCreated` hook event and its blocking behavior
* Preserved task notifications when backgrounding a running command with Ctrl+B
* PowerShell tool on Windows: external-command arguments containing both a double-quote and whitespace now prompt instead of auto-allowing (PS 5.1 argument-splitting hardening)
* `/env` now applies to PowerShell tool commands (previously only affected Bash)
* `/usage` now hides redundant "Current week (Sonnet only)" bar for Pro and Enterprise plans
* Image paste no longer inserts a trailing space
* Pasting `!command` into an empty prompt now enters bash mode, matching typed `!` behavior
* `/buddy` is here for April 1st — hatch a small creature that watches you code

**Improved**

* Improved collapsed tool summary to show "Listed N directories" for `ls`/`tree`/`du` instead of "Read N files"
* Improved Bash tool to warn when a formatter/linter command modifies files you have previously read, preventing stale-edit errors
* Improved `@`-mention typeahead to rank source files above MCP resources with similar names
* Improved PowerShell tool prompt with version-appropriate syntax guidance (5.1 vs 7+)

**30 bug fixes**

* Fixed `Edit(//path/**)` and `Read(//path/**)` allow rules to check the resolved symlink target, not just the requested path
* Fixed voice push-to-talk not activating for some modifier-combo bindings, and voice mode on Windows failing with "WebSocket upgrade rejected with HTTP 101"
* Fixed Edit/Write tools doubling CRLF on Windows and stripping Markdown hard line breaks (two trailing spaces)
* Fixed `StructuredOutput` schema cache bug causing \~50% failure rate when using multiple schemas
* Fixed memory leak where large JSON inputs were retained as LRU cache keys in long-running sessions
* Fixed a crash when removing a message from very large session files (over 50MB)
* Fixed LSP server zombie state after crash — server now restarts on next request instead of failing until session restart
* Fixed prompt history entries containing CJK or emoji being silently dropped when they fall on a 4KB boundary in `~/.claude/history.jsonl`
* Fixed `/stats` undercounting tokens by excluding subagent usage, and losing historical data beyond 30 days when the stats cache format changes
* Fixed `-p --resume` hangs when the deferred tool input exceeds 64KB or no deferred marker exists, and `-p --continue` not resuming deferred tools
* Fixed `claude-cli://` deep links not opening on macOS
* Fixed MCP tool errors truncating to only the first content block when the server returns multi-element error content
* Fixed skill reminders and other system context being dropped when sending messages with images via the SDK
* Fixed PreToolUse/PostToolUse hooks to receive `file_path` as an absolute path for Write/Edit/Read tools, matching the documented behavior
* Fixed autocompact thrash loop — now detects when context refills to the limit immediately after compacting three times in a row and stops with an actionable error instead of burning API calls
* Fixed prompt cache misses in long sessions caused by tool schema bytes changing mid-session
* Fixed nested CLAUDE.md files being re-injected dozens of times in long sessions that read many files
* Fixed `--resume` crash when transcript contains a tool result from an older CLI version or interrupted write
* Fixed misleading "Rate limit reached" message when the API returned an entitlement error — now shows the actual error with actionable hints
* Fixed hooks `if` condition filtering not matching compound commands (`ls && git push`) or commands with env-var prefixes (`FOO=bar git push`)
* Fixed collapsed search/read group badges duplicating in terminal scrollback during heavy parallel tool use
* Fixed notification `invalidates` not clearing the currently-displayed notification immediately
* Fixed prompt briefly disappearing after submit when background messages arrived during processing
* Fixed Devanagari and other combining-mark text being truncated in assistant output
* Fixed rendering artifacts on main-screen terminals after layout shifts
* Fixed voice mode failing to request microphone permission on macOS Apple Silicon
* Fixed Shift+Enter submitting instead of inserting a newline on Windows Terminal Preview 1.25
* Fixed periodic UI jitter during streaming in iTerm2 when running inside tmux
* Fixed PowerShell tool incorrectly reporting failures when commands like `git push` wrote progress to stderr on Windows PowerShell 5.1
* Fixed a potential out-of-memory crash when the Edit tool was used on very large files (>1 GiB)

**2.1.87**

March 29, 2026

* Fixed messages in Cowork Dispatch not getting delivered

**2.1.86**

March 27, 2026

**Added**

* Added `X-Claude-Code-Session-Id` header to API requests so proxies can aggregate requests by session without parsing the body
* Added `.jj` and `.sl` to VCS directory exclusion lists so Grep and file autocomplete don't descend into Jujutsu or Sapling metadata

**Changed**

* Reduced startup event-loop stalls when many claude.ai MCP connectors are configured (macOS keychain cache extended from 5s to 30s)
* Reduced token overhead when mentioning files with `@` — raw string content no longer JSON-escaped
* Memory filenames in the "Saved N memories" notice now highlight on hover and open on click
* Skill descriptions in the `/skills` listing are now capped at 250 characters to reduce context usage
* Changed `/skills` menu to sort alphabetically for easier scanning
* Auto mode now shows "unavailable for your plan" when disabled by plan restrictions (was "temporarily unavailable")
* Read tool now uses compact line-number format and deduplicates unchanged re-reads, reducing token usage

**Improved**

* Improved prompt cache hit rate for Bedrock, Vertex, and Foundry users by removing dynamic content from tool descriptions

**16 bug fixes**

* Fixed `--resume` failing with "tool_use ids were found without tool_result blocks" on sessions created before v2.1.85
* Fixed Write/Edit/Read failing on files outside the project root (e.g., `~/.claude/CLAUDE.md`) when conditional skills or rules are configured
* Fixed unnecessary config disk writes on every skill invocation that could cause performance issues and config corruption on Windows
* Fixed potential out-of-memory crash when using `/feedback` on very long sessions with large transcript files
* Fixed `--bare` mode dropping MCP tools in interactive sessions and silently discarding messages enqueued mid-turn
* Fixed the `c` shortcut copying only \~20 characters of the OAuth login URL instead of the full URL
* Fixed masked input (e.g., OAuth code paste) leaking the start of the token when wrapping across multiple lines on narrow terminals
* Fixed official marketplace plugin scripts failing with "Permission denied" on macOS/Linux since v2.1.83
* Fixed statusline showing another session's model when running multiple Claude Code instances and using `/model` in one of them
* Fixed scroll not following new messages after wheel scroll or click-to-select at the bottom of a long conversation
* Fixed `/plugin` uninstall dialog: pressing `n` now correctly uninstalls the plugin while preserving its data directory
* Fixed a regression where pressing Enter after clicking could leave the transcript blank until the response arrived
* Fixed `ultrathink` hint lingering after deleting the keyword
* Fixed memory growth in long sessions from markdown/highlight render caches retaining full content strings
* \[VSCode] Fixed extension incorrectly showing "Not responding" during long-running operations
* \[VSCode] Fixed extension defaulting Max plan users to Sonnet after the OAuth token refreshes (8 hours after login)

**2.1.85**

March 26, 2026

**Added**

* Added `CLAUDE_CODE_MCP_SERVER_NAME` and `CLAUDE_CODE_MCP_SERVER_URL` environment variables to MCP `headersHelper` scripts, allowing one helper to serve multiple servers
* Added conditional `if` field for hooks using permission rule syntax (e.g., `Bash(git *)`) to filter when they run, reducing process spawning overhead
* Added timestamp markers in transcripts when scheduled tasks (`/loop`, `CronCreate`) fire
* Added trailing space after `[Image #N]` placeholder when pasting images

**Changed**

* Deep link queries (`claude-cli://open?q=…`) now support up to 5,000 characters, with a "scroll to review" warning for long pre-filled prompts
* MCP OAuth now follows RFC 9728 Protected Resource Metadata discovery to find the authorization server
* Plugins blocked by organization policy (`managed-settings.json`) can no longer be installed or enabled, and are hidden from marketplace views
* PreToolUse hooks can now satisfy `AskUserQuestion` by returning `updatedInput` alongside `permissionDecision: "allow"`, enabling headless integrations that collect answers via their own UI
* `tool_parameters` in OpenTelemetry tool_result events are now gated behind `OTEL_LOG_TOOL_DETAILS=1`
* Reduced UI stutter when compaction triggers on large sessions

**Improved**

* Improved @-mention file autocomplete performance on large repositories
* Improved PowerShell dangerous command detection
* Improved scroll performance with large transcripts by replacing WASM yoga-layout with a pure TypeScript implementation

**17 bug fixes**

* Fixed `/compact` failing with "context exceeded" when the conversation has grown too large for the compact request itself to fit
* Fixed `/plugin enable` and `/plugin disable` failing when a plugin's install location differs from where it's declared in settings
* Fixed `--worktree` exiting with an error in non-git repositories before the `WorktreeCreate` hook could run
* Fixed `deniedMcpServers` setting not blocking claude.ai MCP servers
* Fixed `switch_display` in the computer-use tool returning "not available in this session" on multi-monitor setups
* Fixed crash when `OTEL_LOGS_EXPORTER`, `OTEL_METRICS_EXPORTER`, or `OTEL_TRACES_EXPORTER` is set to `none`
* Fixed diff syntax highlighting not working in non-native builds
* Fixed MCP step-up authorization failing when a refresh token exists — servers requesting elevated scopes via `403 insufficient_scope` now correctly trigger the re-authorization flow
* Fixed memory leak in remote sessions when a streaming response is interrupted
* Fixed persistent ECONNRESET errors during edge connection churn by using a fresh TCP connection on retry
* Fixed prompts getting stuck in the queue after running certain slash commands, with up-arrow unable to retrieve them
* Fixed Python Agent SDK: `type:'sdk'` MCP servers passed via `--mcp-config` are no longer dropped during startup
* Fixed raw key sequences appearing in the prompt when running over SSH or in the VS Code integrated terminal
* Fixed Remote Control session status staying stuck on "Requires Action" after a permission is resolved
* Fixed shift+enter and meta+enter being intercepted by typeahead suggestions instead of inserting newlines
* Fixed stale content bleeding through when scrolling up during streaming
* Fixed terminal left in enhanced keyboard mode after exit in Ghostty, Kitty, WezTerm, and other terminals supporting the Kitty keyboard protocol — Ctrl+C and Ctrl+D now work correctly after quitting

**2.1.84**

March 26, 2026

**Added**

* Added PowerShell tool for Windows as an opt-in preview. Learn more at [https://code.claude.com/docs/en/tools-reference#powershell-tool](https://code.claude.com/docs/en/tools-reference#powershell-tool)
* Added `ANTHROPIC_DEFAULT_{OPUS,SONNET,HAIKU}_MODEL_SUPPORTS` env vars to override effort/thinking capability detection for pinned default models for 3p (Bedrock, Vertex, Foundry), and `_MODEL_NAME`/`_DESCRIPTION` to customize the `/model` picker label
* Added `CLAUDE_STREAM_IDLE_TIMEOUT_MS` env var to configure the streaming idle watchdog threshold (default 90s)
* Added `TaskCreated` hook that fires when a task is created via `TaskCreate`
* Added `WorktreeCreate` hook support for `type: "http"` — return the created worktree path via `hookSpecificOutput.worktreePath` in the response JSON
* Added `allowedChannelPlugins` managed setting for team/enterprise admins to define a channel plugin allowlist
* Added `x-client-request-id` header to API requests for debugging timeouts
* Added idle-return prompt that nudges users returning after 75+ minutes to `/clear`, reducing unnecessary token re-caching on stale sessions
* \[VSCode] Added rate limit warning banner with usage percentage and reset time

**Changed**

* Deep links (`claude-cli://`) now open in your preferred terminal instead of whichever terminal happens to be first in the detection list
* Rules and skills `paths:` frontmatter now accepts a YAML list of globs
* MCP tool descriptions and server instructions are now capped at 2KB to prevent OpenAPI-generated servers from bloating context
* MCP servers configured both locally and via claude.ai connectors are now deduplicated — the local config wins
* Background bash tasks that appear stuck on an interactive prompt now surface a notification after \~45 seconds
* Token counts ≥1M now display as "1.5m" instead of "1512.6k"
* Global system-prompt caching now works when `ToolSearch` is enabled, including for users with MCP tools configured
* Reduced scroll-to-top resets in long sessions by making the message window immune to compaction and grouping changes
* Reduced terminal flickering when animated tool progress scrolls above the viewport
* Changed issue/PR references to only become clickable links when written as `owner/repo#123` — bare `#123` is no longer auto-linked
* Slash commands unavailable for the current auth setup (`/voice`, `/mobile`, `/chrome`, `/upgrade`, etc.) are now hidden instead of shown
* Stats screenshot (Ctrl+S in /stats) now works in all builds and is 16× faster

**5 improvements**

* Improved detection for dangerous removals of Windows drive roots (`C:\`, `C:\Windows`, etc.)
* Improved interactive startup by \~30ms by running `setup()` in parallel with slash command and agent loading
* Improved startup for `claude "prompt"` with MCP servers — the REPL now renders immediately instead of blocking until all servers connect
* Improved Remote Control to show a specific reason when blocked instead of a generic "not yet enabled" message
* Improved p90 prompt cache rate

**14 bug fixes**

* Fixed voice push-to-talk: holding the voice key no longer leaks characters into the text input, and transcripts now insert at the correct position
* Fixed up/down arrow keys being unresponsive when a footer item is focused
* Fixed `Ctrl+U` (kill-to-line-start) being a no-op at line boundaries in multiline input, so repeated `Ctrl+U` now clears across lines
* Fixed null-unbinding a default chord binding (e.g. `"ctrl+x ctrl+k": null`) still entering chord-wait mode instead of freeing the prefix key
* Fixed mouse events inserting literal "mouse" text into transcript search input
* Fixed workflow subagents failing with API 400 when the outer session uses `--json-schema` and the subagent also specifies a schema
* Fixed missing background color behind certain emoji in user message bubbles on some terminals
* Fixed the "allow Claude to edit its own settings for this session" permission option not sticking for users with `Edit(.claude)` allow rules
* Fixed a hang when generating attachment snippets for large edited files
* Fixed MCP tool/resource cache leak on server reconnect
* Fixed a startup performance issue where partial clone repositories (Scalar/GVFS) triggered mass blob downloads
* Fixed native terminal cursor not tracking the text input caret, so IME composition (CJK input) now renders inline and screen readers can follow the input position
* Fixed spurious "Not logged in" errors on macOS caused by transient keychain read failures
* Fixed cold-start race where core tools could be deferred without their bypass active, causing Edit/Write to fail with InputValidationError on typed parameters

**2.1.83**

March 25, 2026

**Added**

* Added `managed-settings.d/` drop-in directory alongside `managed-settings.json`, letting separate teams deploy independent policy fragments that merge alphabetically
* Added `CwdChanged` and `FileChanged` hook events for reactive environment management (e.g., direnv)
* Added `sandbox.failIfUnavailable` setting to exit with an error when sandbox is enabled but cannot start, instead of running unsandboxed
* Added `disableDeepLinkRegistration` setting to prevent `claude-cli://` protocol handler registration
* Added `CLAUDE_CODE_SUBPROCESS_ENV_SCRUB=1` to strip Anthropic and cloud provider credentials from subprocess environments (Bash tool, hooks, MCP stdio servers)
* Added transcript search — press `/` in transcript mode (`Ctrl+O`) to search, `n`/`N` to step through matches
* Added `Ctrl+X Ctrl+E` as an alias for opening the external editor (readline-native binding; `Ctrl+G` still works)
* Added `CLAUDE_CODE_DISABLE_NONSTREAMING_FALLBACK` env var to disable the non-streaming fallback when streaming fails
* \[VSCode] Added Esc-twice (or `/rewind`) to open a keyboard-navigable rewind picker

**Changed**

* Pasted images now insert an `[Image #N]` chip at the cursor so you can reference them positionally in your prompt
* Agents can now declare `initialPrompt` in frontmatter to auto-submit a first turn
* `chat:killAgents` and `chat:fastMode` are now rebindable via `~/.claude/keybindings.json`
* Reduced `WebFetch` peak memory usage for large pages
* Reduced scrollback resets in long sessions from once per turn to once per \~50 messages
* Faster `claude -p` startup with unauthenticated HTTP/SSE MCP servers (\~600ms saved)
* Bash ghost-text suggestions now include just-submitted commands immediately
* Increased non-streaming fallback token cap (21k → 64k) and timeout (120s → 300s local) so fallback requests are less likely to be truncated
* Interrupting a prompt before any response now automatically restores your input so you can edit and resubmit
* `/status` now works while Claude is responding, instead of being queued until the turn finishes
* Plugin MCP servers that duplicate an org-managed connector are now suppressed instead of running a second connection
* Linux: respect `XDG_DATA_HOME` when registering the `claude-cli://` protocol handler
* Changed "stop all background agents" keybinding from `Ctrl+F` to `Ctrl+X Ctrl+K` to stop shadowing readline forward-char
* Deprecated `TaskOutput` tool in favor of using `Read` on the background task's output file path
* Plugin options (`manifest.userConfig`) now available externally — plugins can prompt for configuration at enable time, with `sensitive: true` values stored in keychain (macOS) or protected credentials file (other platforms)
* Claude can now reference the on-disk path of clipboard-pasted images for file operations
* `Ctrl+L` now clears the screen and forces a full redraw — use this to recover when Cmd+K leaves the UI partially blank. Use `Ctrl+U` or double-Esc to clear prompt input.
* `--bare -p` (SDK pattern) is \~14% faster to the API request
* Memory: `MEMORY.md` index now truncates at 25KB as well as 200 lines
* Disabled `AskUserQuestion` and plan-mode tools when `--channels` is active
* \[VSCode] Spinner now turns red with "Not responding" when the backend hasn't responded for 60 seconds

**5 improvements**

* Improved Bedrock SDK cold-start latency by overlapping profile fetch with other boot work
* Improved `--resume` memory usage and startup latency on large sessions
* Improved plugin startup — commands, skills, and agents now load from disk cache without re-fetching
* Improved Remote Control session titles: AI-generated titles now appear within seconds of the first message
* Improved `WebFetch` to identify as `Claude-User` so site operators can recognize and allowlist Claude Code traffic via `robots.txt`

**41 bug fixes**

* Fixed mouse tracking escape sequences leaking to shell prompt after exit
* Fixed Claude Code hanging on exit on macOS
* Fixed screen flashing blank after being idle for a few seconds
* Fixed a hang when diffing very large files with few common lines — diffs now time out after 5 seconds and fall back gracefully
* Fixed a 1–8 second UI freeze on startup when voice input was enabled, caused by eagerly loading the native audio module
* Fixed a startup regression where Claude Code would wait \~3s for claude.ai MCP config fetch before proceeding
* Fixed `--mcp-config` CLI flag bypassing `allowedMcpServers`/`deniedMcpServers` managed policy enforcement
* Fixed claude.ai MCP connectors (Slack, Gmail, etc.) not being available in single-turn `--print` mode
* Fixed `caffeinate` process not properly terminating when Claude Code exits, preventing Mac from sleeping
* Fixed bash mode not activating when tab-accepting `!`-prefixed command suggestions
* Fixed stale slash command selection showing wrong highlighted command after navigating suggestions
* Fixed `/config` menu showing both the search cursor and list selection at the same time
* Fixed background subagents becoming invisible after context compaction, which could cause duplicate agents to be spawned
* Fixed background agent tasks staying stuck in "running" state when git or API calls hang during cleanup
* Fixed `--channels` showing "Channels are not currently available" on first launch after upgrade
* Fixed uninstalled plugin hooks continuing to fire until the next session
* Fixed queued commands flickering during streaming responses
* Fixed slash commands being sent to the model as text when submitted while a message is processing
* Fixed scrollback jumping when collapsed read/search groups finish after scrolling offscreen
* Fixed scrollback jumping to top when the model starts or stops thinking
* Fixed SDK session history loss on resume caused by hook progress/attachment messages forking the parentUuid chain
* Fixed copy-on-select not firing when you release the mouse outside the terminal window
* Fixed ghost characters appearing in height-constrained lists when items overflow
* Fixed `Ctrl+B` interfering with readline backward-char at an idle prompt — it now only fires when a foreground task can be backgrounded
* Fixed tool result files never being cleaned up, ignoring the `cleanupPeriodDays` setting
* Fixed space key being swallowed for up to 3 seconds after releasing voice hold-to-talk
* Fixed ALSA library errors corrupting the terminal UI when using voice mode on Linux without audio hardware (Docker, headless, WSL1)
* Fixed voice mode SoX detection on Termux/Android where spawning `which` is kernel-restricted
* Fixed Remote Control sessions showing as Idle in the web session list while actively running
* Fixed footer navigation selecting an invisible Remote Control pill in config-driven mode
* Fixed memory leak in remote sessions where tool use IDs accumulate indefinitely
* Fixed API 400 error when a pasted image was queued during a failing tool call
* Fixed MCP tool calls hanging indefinitely when an SSE connection drops mid-call and exhausts its reconnection attempts
* Fixed Remote Control session titles showing raw XML when a background agent completed before the first user message
* Fixed remote sessions forgetting conversation history after a container restart due to progress-message gaps in the resumed transcript chain
* Fixed remote sessions requiring re-login on transient auth errors instead of retrying automatically
* Fixed `rg ... | wc -l` and similar piped commands hanging and returning `0` in sandbox mode on Linux
* Fixed voice input hold-to-talk not activating when a CJK IME inserts a full-width space
* Fixed `--worktree` hanging silently when the worktree name contained a forward slash
* \[VSCode] Fixed session history not loading correctly when reopening a session via URL or after restart
* \[VSCode] Fixed "Fork conversation from here" and rewind actions failing silently after the session cache goes stale

**2.1.81**

March 20, 2026

**Added**

* Added `--bare` flag for scripted `-p` calls — skips hooks, LSP, plugin sync, and skill directory walks; requires `ANTHROPIC_API_KEY` or an `apiKeyHelper` via `--settings` (OAuth and keychain auth disabled); auto-memory fully disabled
* Added `--channels` permission relay — channel servers that declare the permission capability can forward tool approval prompts to your phone

**Changed**

* Resuming a session that was in a worktree now switches back to that worktree
* Updated MCP OAuth to support Client ID Metadata Document (CIMD / SEP-991) for servers without Dynamic Client Registration
* Changed plan mode to hide the "clear context" option by default (restore with `"showClearContextOnPlanAccept": true`)
* Disabled line-by-line response streaming on Windows (including WSL in Windows Terminal) due to rendering issues

**Improved**

* Improved MCP read/search tool calls to collapse into a single "Queried `{server}`" line (expand with Ctrl+O)
* Improved `!` bash mode discoverability — Claude now suggests it when you need to run an interactive command
* Improved plugin freshness — ref-tracked plugins now re-clone on every load to pick up upstream changes
* Improved Remote Control session titles to refresh after your third message

**17 bug fixes**

* Fixed multiple concurrent Claude Code sessions requiring repeated re-authentication when one session refreshes its OAuth token
* Fixed voice mode silently swallowing retry failures and showing a misleading "check your network" message instead of the actual error
* Fixed voice mode audio not recovering when the server silently drops the WebSocket connection
* Fixed `CLAUDE_CODE_DISABLE_EXPERIMENTAL_BETAS` not suppressing the structured-outputs beta header, causing 400 errors on proxy gateways forwarding to Vertex/Bedrock
* Fixed `--channels` bypass for Team/Enterprise orgs with no other managed settings configured
* Fixed a crash on Node.js 18
* Fixed unnecessary permission prompts for Bash commands containing dashes in strings
* Fixed plugin hooks blocking prompt submission when the plugin directory is deleted mid-session
* Fixed a race condition where background agent task output could hang indefinitely when the task completed between polling intervals
* Fixed `/btw` not including pasted text when used during an active response
* Fixed a race where fast Cmd+Tab followed by paste could beat the clipboard copy under tmux
* Fixed terminal tab title not updating with an auto-generated session description
* Fixed invisible hook attachments inflating the message count in transcript mode
* Fixed Remote Control sessions showing a generic title instead of deriving from the first prompt
* Fixed `/rename` not syncing the title for Remote Control sessions
* Fixed Remote Control `/exit` not reliably archiving the session
* \[VSCode] Fixed Windows PATH inheritance for Bash tool when using Git Bash (regression in v2.1.78)

**2.1.80**

March 19, 2026

**Added**

* Added `rate_limits` field to statusline scripts for displaying Claude.ai rate limit usage (5-hour and 7-day windows with `used_percentage` and `resets_at`)
* Added `source: 'settings'` plugin marketplace source — declare plugin entries inline in settings.json
* Added CLI tool usage detection to plugin tips, in addition to file pattern matching
* Added `effort` frontmatter support for skills and slash commands to override the model effort level when invoked
* Added `--channels` (research preview) — allow MCP servers to push messages into your session

**Changed**

* Simplified plugin install tips to use a single `/plugin install` command instead of a two-step flow
* Reduced memory usage on startup in large repositories (\~80 MB saved on 250k-file repos)

**Improved**

* Improved responsiveness of `@` file autocomplete in large git repositories
* Improved `/effort` to show what auto currently resolves to, matching the status bar indicator
* Improved `/permissions` — Tab and arrow keys now switch tabs from within a list
* Improved background tasks panel — left arrow now closes from the list view

**6 bug fixes**

* Fixed `--resume` dropping parallel tool results — sessions with parallel tool calls now restore all tool_use/tool_result pairs instead of showing `[Tool result missing]` placeholders
* Fixed voice mode WebSocket failures caused by Cloudflare bot detection on non-browser TLS fingerprints
* Fixed 400 errors when using fine-grained tool streaming through API proxies, Bedrock, or Vertex
* Fixed `/remote-control` appearing for gateway and third-party provider deployments where it cannot function
* Fixed `/sandbox` tab switching not responding to Tab or arrow keys
* Fixed managed settings (`enabledPlugins`, `permissions.defaultMode`, policy-set env vars) not being applied at startup when `remote-settings.json` was cached from a prior session

**2.1.79**

March 18, 2026

**Added**

* Added `--console` flag to `claude auth login` for Anthropic Console (API billing) authentication
* Added "Show turn duration" toggle to the `/config` menu
* \[VSCode] Added `/remote-control` — bridge your session to claude.ai/code to continue from a browser or phone

**Changed**

* `CLAUDE_CODE_PLUGIN_SEED_DIR` now supports multiple seed directories separated by the platform path delimiter (`:` on Unix, `;` on Windows)
* \[VSCode] Session tabs now get AI-generated titles based on your first message

**Improved**

* Improved startup memory usage by \~18MB across all scenarios
* Improved non-streaming API fallback with a 2-minute per-attempt timeout, preventing sessions from hanging indefinitely

**11 bug fixes**

* Fixed `claude -p` hanging when spawned as a subprocess without explicit stdin (e.g. Python `subprocess.run`)
* Fixed Ctrl+C not working in `-p` (print) mode
* Fixed `/btw` returning the main agent's output instead of answering the side question when triggered during streaming
* Fixed voice mode not activating correctly on startup when `voiceEnabled: true` is set
* Fixed left/right arrow tab navigation in `/permissions`
* Fixed `CLAUDE_CODE_DISABLE_TERMINAL_TITLE` not preventing terminal title from being set on startup
* Fixed custom status line showing nothing when workspace trust is blocking it
* Fixed enterprise users being unable to retry on rate limit (429) errors
* Fixed `SessionEnd` hooks not firing when using interactive `/resume` to switch sessions
* \[VSCode] Fixed the thinking pill showing "Thinking" instead of "Thought for Ns" after a response completes
* \[VSCode] Fixed missing session diff button when opening sessions from the left sidebar

**2.1.78**

March 17, 2026

**Added**

* Added `StopFailure` hook event that fires when the turn ends due to an API error (rate limit, auth failure, etc.)
* Added `${CLAUDE_PLUGIN_DATA}` variable for plugin persistent state that survives plugin updates; `/plugin uninstall` prompts before deleting it
* Added `effort`, `maxTurns`, and `disallowedTools` frontmatter support for plugin-shipped agents
* Added `ANTHROPIC_CUSTOM_MODEL_OPTION` env var to add a custom entry to the `/model` picker, with optional `_NAME` and `_DESCRIPTION` suffixed vars for display

**Changed**

* Terminal notifications (iTerm2/Kitty/Ghostty popups, progress bar) now reach the outer terminal when running inside tmux with `set -g allow-passthrough on`
* Response text now streams line-by-line as it's generated

**Improved**

* Improved memory usage and startup time when resuming large sessions

**19 bug fixes**

* Fixed `git log HEAD` failing with "ambiguous argument" inside sandboxed Bash on Linux, and stub files polluting `git status` in the working directory
* Fixed `cc log` and `--resume` silently truncating conversation history on large sessions (>5 MB) that used subagents
* Fixed infinite loop when API errors triggered stop hooks that re-fed blocking errors to the model
* Fixed `deny: ["mcp__servername"]` permission rules not removing MCP server tools before sending to the model, allowing it to see and attempt blocked tools
* Fixed `sandbox.filesystem.allowWrite` not working with absolute paths (previously required `//` prefix)
* Fixed `/sandbox` Dependencies tab showing Linux prerequisites on macOS instead of macOS-specific info
* **Security:** Fixed silent sandbox disable when `sandbox.enabled: true` is set but dependencies are missing — now shows a visible startup warning
* Fixed `.git`, `.claude`, and other protected directories being writable without a prompt in `bypassPermissions` mode
* Fixed ctrl+u in normal mode scrolling instead of readline kill-line (ctrl+u/ctrl+d half-page scroll moved to transcript mode only)
* Fixed voice mode modifier-combo push-to-talk keybindings (e.g. ctrl+k) requiring a hold instead of activating immediately
* Fixed voice mode not working on WSL2 with WSLg (Windows 11); WSL1/Win10 users now get a clear error
* Fixed `--worktree` flag not loading skills and hooks from the worktree directory
* Fixed `CLAUDE_CODE_DISABLE_GIT_INSTRUCTIONS` and `includeGitInstructions` setting not suppressing the git status section in the system prompt
* Fixed Bash tool not finding Homebrew and other PATH-dependent binaries when VS Code is launched from Dock/Spotlight
* Fixed washed-out Claude orange color in VS Code/Cursor/code-server terminals that don't advertise truecolor support
* Fixed `ANTHROPIC_BETAS` environment variable being silently ignored when using Haiku models
* Fixed queued prompts being concatenated without a newline separator
* \[VSCode] Fixed a brief flash of the login screen when opening the sidebar while already authenticated
* \[VSCode] Fixed "API Error: Rate limit reached" when selecting Opus — model dropdown no longer offers 1M context variant to subscribers whose plan tier is unknown

**2.1.77**

March 17, 2026

**Added**

* Added `allowRead` sandbox filesystem setting to re-allow read access within `denyRead` regions

**Changed**

* Increased default maximum output token limits for Claude Opus 4.6 to 64k tokens, and the upper bound for Opus 4.6 and Sonnet 4.6 models to 128k tokens
* `/copy` now accepts an optional index: `/copy N` copies the Nth-latest assistant response
* Faster startup on macOS (\~60ms) by reading keychain credentials in parallel with module loading
* Faster `--resume` on fork-heavy and very large sessions — up to 45% faster loading and \~100-150MB less peak memory
* Background bash tasks are now killed if output exceeds 5GB, preventing runaway processes from filling disk
* Sessions are now auto-named from plan content when you accept a plan
* Show a notice when `apiKeyHelper` takes longer than 10s, preventing it from blocking the main loop
* The Agent tool no longer accepts a `resume` parameter — use `SendMessage({to: agentId})` to continue a previously spawned agent
* `SendMessage` now auto-resumes stopped agents in the background instead of returning an error
* Renamed `/fork` to `/branch` (`/fork` still works as an alias)
* \[VSCode] When option+click doesn't trigger native selection on macOS, the footer now points to the `macOptionClickForcesSelection` setting

**Improved**

* Improved Esc to abort in-flight non-streaming API requests
* Improved `claude plugin validate` to check skill, agent, and command frontmatter plus `hooks/hooks.json`, catching YAML parse errors and schema violations
* Improved headless mode plugin installation to compose correctly with `CLAUDE_CODE_PLUGIN_SEED_DIR`
* \[VSCode] Improved plan preview tab titles to use the plan's heading instead of "Claude's Plan"

**28 bug fixes**

* Fixed "Always Allow" on compound bash commands (e.g. `cd src && npm test`) saving a single rule for the full string instead of per-subcommand, leading to dead rules and repeated permission prompts
* Fixed auto-updater starting overlapping binary downloads when the slash-command overlay repeatedly opened and closed, accumulating tens of gigabytes of memory
* Fixed `--resume` silently truncating recent conversation history due to a race between memory-extraction writes and the main transcript
* Fixed PreToolUse hooks returning `"allow"` bypassing `deny` permission rules, including enterprise managed settings
* Fixed Write tool silently converting line endings when overwriting CRLF files or creating files in CRLF directories
* Fixed memory growth in long-running sessions from progress messages surviving compaction
* Fixed cost and token usage not being tracked when the API falls back to non-streaming mode
* Fixed `CLAUDE_CODE_DISABLE_EXPERIMENTAL_BETAS` not stripping beta tool-schema fields, causing proxy gateways to reject requests
* Fixed Bash tool reporting errors for successful commands when the system temp directory path contains spaces
* Fixed paste being lost when typing immediately after pasting
* Fixed Ctrl+D in `/feedback` text input deleting forward instead of the second press exiting the session
* Fixed API error when dragging a 0-byte image file into the prompt
* Fixed Claude Desktop sessions incorrectly using the terminal CLI's configured API key instead of OAuth
* Fixed `git-subdir` plugins at different subdirectories of the same monorepo commit colliding in the plugin cache
* Fixed ordered list numbers not rendering in terminal UI
* Fixed a race condition where stale-worktree cleanup could delete an agent worktree just resumed from a previous crash
* Fixed input deadlock when opening `/mcp` or similar dialogs while the agent is running
* Fixed Backspace and Delete keys not working in vim NORMAL mode
* Fixed status line not updating when vim mode is toggled on or off
* Fixed hyperlinks opening twice on Cmd+click in VS Code, Cursor, and other xterm.js-based terminals
* Fixed background colors rendering as terminal-default inside tmux with default configuration
* Fixed iTerm2 session crash when selecting text inside tmux over SSH
* Fixed clipboard copy silently failing in tmux sessions; copy toast now indicates whether to paste with `⌘V` or tmux `prefix+]`
* Fixed `←`/`→` accidentally switching tabs in settings, permissions, and sandbox dialogs while navigating lists
* Fixed IDE integration not auto-connecting when Claude Code is launched inside tmux or screen
* Fixed CJK characters visually bleeding into adjacent UI elements when clipped at the right edge
* Fixed teammate panes not closing when the leader exits
* Fixed iTerm2 auto mode not detecting iTerm2 for native split-pane teammates

**2.1.76**

March 14, 2026

**Added**

* Added MCP elicitation support — MCP servers can now request structured input mid-task via an interactive dialog (form fields or browser URL)
* Added new `Elicitation` and `ElicitationResult` hooks to intercept and override responses before they're sent back
* Added `-n` / `--name <name>` CLI flag to set a display name for the session at startup
* Added `worktree.sparsePaths` setting for `claude --worktree` in large monorepos to check out only the directories you need via git sparse-checkout
* Added `PostCompact` hook that fires after compaction completes
* Added `/effort` slash command to set model effort level
* Added session quality survey — enterprise admins can configure the sample rate via the `feedbackSurveyRate` setting

**Changed**

* Updated `--plugin-dir` to only accept one path to support subcommands — use repeated `--plugin-dir` for multiple directories

**7 improvements**

* Improved `--worktree` startup performance by reading git refs directly and skipping redundant `git fetch` when the remote branch is already available locally
* Improved background agent behavior — killing a background agent now preserves its partial results in the conversation context
* Improved model fallback notifications — now always visible instead of hidden behind verbose mode, with human-friendly model names
* Improved blockquote readability on dark terminal themes — text is now italic with a left bar instead of dim
* Improved stale worktree cleanup — worktrees left behind after an interrupted parallel run are now automatically cleaned up
* Improved Remote Control session titles — now derived from your first prompt instead of showing "Interactive session"
* Improved `/voice` to show your dictation language on enable and warn when your `language` setting isn't supported for voice input

**20 bug fixes**

* Fixed deferred tools (loaded via `ToolSearch`) losing their input schemas after conversation compaction, causing array and number parameters to be rejected with type errors
* Fixed slash commands showing "Unknown skill"
* Fixed plan mode asking for re-approval after the plan was already accepted
* Fixed voice mode swallowing keypresses while a permission dialog or plan editor was open
* Fixed `/voice` not working on Windows when installed via npm
* Fixed spurious "Context limit reached" when invoking a skill with `model:` frontmatter on a 1M-context session
* Fixed "adaptive thinking is not supported on this model" error when using non-standard model strings
* Fixed `Bash(cmd:*)` permission rules not matching when a quoted argument contains `#`
* Fixed "don't ask again" in the Bash permission dialog showing the full raw command for pipes and compound commands
* Fixed auto-compaction retrying indefinitely after consecutive failures — a circuit breaker now stops after 3 attempts
* Fixed MCP reconnect spinner persisting after successful reconnection
* Fixed LSP plugins not registering servers when the LSP Manager initialized before marketplaces were reconciled
* Fixed clipboard copying in tmux over SSH — now attempts both direct terminal write and tmux clipboard integration
* Fixed `/export` showing only the filename instead of the full file path in the success message
* Fixed transcript not auto-scrolling to new messages after selecting text
* Fixed Escape key not working to exit the login method selection screen
* Fixed several Remote Control issues: sessions silently dying when the server reaps an idle environment, rapid messages being queued one-at-a-time instead of batched, and stale work items causing redelivery after JWT refresh
* Fixed bridge sessions failing to recover after extended WebSocket disconnects
* Fixed slash commands not found when typing the exact name of a soft-hidden command
* \[VSCode] Fixed gitignore patterns containing commas silently excluding entire filetypes from the @-mention file picker

**2.1.75**

March 13, 2026

**Added**

* Added 1M context window for Opus 4.6 by default for Max, Team, and Enterprise plans (previously required extra usage)
* Added `/color` command for all users to set a prompt-bar color for your session
* Added session name display on the prompt bar when using `/rename`
* Added last-modified timestamps to memory files, helping Claude reason about which memories are fresh vs. stale
* Added hook source display (settings/plugin/skill) in permission prompts when a hook requires confirmation

**Changed**

* Suppressed async hook completion messages by default (visible with `--verbose` or transcript mode)
* Breaking change: Removed deprecated Windows managed settings fallback at `C:\ProgramData\ClaudeCode\managed-settings.json` — use `C:\Program Files\ClaudeCode\managed-settings.json`

**Improved**

* Improved startup performance on macOS non-MDM machines by skipping unnecessary subprocess spawns

**11 bug fixes**

* Fixed voice mode not activating correctly on fresh installs without toggling `/voice` twice
* Fixed the Claude Code header not updating the displayed model name after switching models with `/model` or Option+P
* Fixed session crash when an attachment message computation returns undefined values
* Fixed Bash tool mangling `!` in piped commands (e.g., `jq 'select(.x != .y)'` now works correctly)
* Fixed managed-disabled plugins showing up in the `/plugin` Installed tab — plugins force-disabled by your organization are now hidden
* Fixed token estimation over-counting for thinking and `tool_use` blocks, preventing premature context compaction
* Fixed corrupted marketplace config path handling
* Fixed `/resume` losing session names after resuming a forked or continued session
* Fixed Esc not closing the `/status` dialog after visiting the Config tab
* Fixed input handling when accepting or rejecting a plan
* Fixed footer hint in agent teams showing "↓ to expand" instead of the correct "shift + ↓ to expand"

**2.1.74**

March 12, 2026

**Added**

* Added actionable suggestions to `/context` command — identifies context-heavy tools, memory bloat, and capacity warnings with specific optimization tips
* Added `autoMemoryDirectory` setting to configure a custom directory for auto-memory storage

**Changed**

* Changed `--plugin-dir` so local dev copies now override installed marketplace plugins with the same name (unless that plugin is force-enabled by managed settings)

**Improved**

* \[VSCode] Improved scroll wheel responsiveness in the integrated terminal with terminal-aware acceleration

**13 bug fixes**

* Fixed memory leak where streaming API response buffers were not released when the generator was terminated early, causing unbounded RSS growth on the Node.js/npm code path
* Fixed managed policy `ask` rules being bypassed by user `allow` rules or skill `allowed-tools`
* Fixed full model IDs (e.g., `claude-opus-4-5`) being silently ignored in agent frontmatter `model:` field and `--agents` JSON config — agents now accept the same model values as `--model`
* Fixed MCP OAuth authentication hanging when the callback port is already in use
* Fixed MCP OAuth refresh never prompting for re-auth after the refresh token expires, for OAuth servers that return errors with HTTP 200 (e.g. Slack)
* Fixed voice mode silently failing on the macOS native binary for users whose terminal had never been granted microphone permission — the binary now includes the `audio-input` entitlement so macOS prompts correctly
* Fixed `SessionEnd` hooks being killed after 1.5 s on exit regardless of `hook.timeout` — now configurable via `CLAUDE_CODE_SESSIONEND_HOOKS_TIMEOUT_MS`
* Fixed `/plugin install` failing inside the REPL for marketplace plugins with local sources
* Fixed marketplace update not syncing git submodules — plugin sources in submodules no longer break after update
* Fixed unknown slash commands with arguments silently dropping input — now shows your input as a warning
* Fixed Hebrew, Arabic, and other RTL text not rendering correctly in Windows Terminal, conhost, and VS Code integrated terminal
* Fixed LSP servers not working on Windows due to malformed file URIs
* \[VSCode] Fixed delete button not working for Untitled sessions

**2.1.73**

March 11, 2026

**Added**

* Added `modelOverrides` setting to map model picker entries to custom provider model IDs (e.g. Bedrock inference profile ARNs)
* Added actionable guidance when OAuth login or connectivity checks fail due to SSL certificate errors (corporate proxies, `NODE_EXTRA_CA_CERTS`)

**Changed**

* Changed default Opus model on Bedrock, Vertex, and Microsoft Foundry to Opus 4.6 (was Opus 4.1)
* Deprecated `/output-style` command — use `/config` instead. Output style is now fixed at session start for better prompt caching

**6 improvements**

* Improved Up arrow after interrupting Claude — now restores the interrupted prompt and rewinds the conversation in one step
* Improved IDE detection speed at startup
* Improved clipboard image pasting performance on macOS
* Improved `/effort` to work while Claude is responding, matching `/model` behavior
* Improved voice mode to automatically retry transient connection failures during rapid push-to-talk re-press
* Improved the Remote Control spawn mode selection prompt with better context

**16 bug fixes**

* Fixed freezes and 100% CPU loops triggered by permission prompts for complex bash commands
* Fixed a deadlock that could freeze Claude Code when many skill files changed at once (e.g. during `git pull` in a repo with a large `.claude/skills/` directory)
* Fixed Bash tool output being lost when running multiple Claude Code sessions in the same project directory
* Fixed subagents with `model: opus`/`sonnet`/`haiku` being silently downgraded to older model versions on Bedrock, Vertex, and Microsoft Foundry
* Fixed background bash processes spawned by subagents not being cleaned up when the agent exits
* Fixed `/resume` showing the current session in the picker
* Fixed `/ide` crashing with `onInstall is not defined` when auto-installing the extension
* Fixed `/loop` not being available on Bedrock/Vertex/Foundry and when telemetry was disabled
* Fixed SessionStart hooks firing twice when resuming a session via `--resume` or `--continue`
* Fixed JSON-output hooks injecting no-op system-reminder messages into the model's context on every turn
* Fixed voice mode session corruption when a slow connection overlaps a new recording
* Fixed Linux sandbox failing to start with "ripgrep (rg) not found" on native builds
* Fixed Linux native modules not loading on Amazon Linux 2 and other glibc 2.26 systems
* Fixed "media_type: Field required" API error when receiving images via Remote Control
* Fixed `/heapdump` failing on Windows with `EEXIST` error when the Desktop folder already exists
* VSCode: Fixed HTTP 400 errors for users behind proxies or on Bedrock/Vertex with Claude 4.5 models

**2.1.72**

March 10, 2026

**Added**

* Added `w` key in `/copy` to write the focused selection directly to a file, bypassing the clipboard (useful over SSH)
* Added optional description argument to `/plan` (e.g., `/plan fix the auth bug`) that enters plan mode and immediately starts
* Added `ExitWorktree` tool to leave an `EnterWorktree` session
* Added `CLAUDE_CODE_DISABLE_CRON` environment variable to immediately stop scheduled cron jobs mid-session
* Added `lsof`, `pgrep`, `tput`, `ss`, `fd`, and `fdfind` to the bash auto-approval allowlist, reducing permission prompts for common read-only operations
* Added support for marketplace git URLs without `.git` suffix (Azure DevOps, AWS CodeCommit)
* VSCode: Added effort level indicator on the input border
* VSCode: Added `vscode://anthropic.claude-code/open` URI handler to open a new Claude Code tab programmatically, with optional `prompt` and `session` query parameters

**Changed**

* Restored the `model` parameter on the Agent tool for per-invocation model overrides
* Simplified effort levels to low/medium/high (removed max) with new symbols (○ ◐ ●) and a brief notification instead of a persistent icon. Use `/effort auto` to reset to default
* Reduced bundle size by \~510 KB
* Changed CLAUDE.md HTML comments (`<!-- ... -->`) to be hidden from Claude when auto-injected. Comments remain visible when read with the Read tool

**6 improvements**

* Improved `/config` — Escape now cancels changes, Enter saves and closes, Space toggles settings
* Improved up-arrow history to show current session's messages first when running multiple concurrent sessions
* Improved voice input transcription accuracy for repo names and common dev terms (regex, OAuth, JSON)
* Improved bash command parsing by switching to a native module — faster initialization and no memory leak
* Improved marketplace clone failure messages to show diagnostic info even when git produces no stderr
* Improved CPU utilization in long sessions

**33 bug fixes**

* Fixed tool search to activate even with `ANTHROPIC_BASE_URL` as long as `ENABLE_TOOL_SEARCH` is set.
* Fixed slow exits when background tasks or hooks were slow to respond
* Fixed agent task progress stuck on "Initializing…"
* Fixed skill hooks firing twice per event when a hooks-enabled skill is invoked by the model
* Fixed several voice mode issues: occasional input lag, false "No speech detected" errors after releasing push-to-talk, and stale transcripts re-filling the prompt after submission
* Fixed `--continue` not resuming from the most recent point after `--compact`
* Fixed bash security parsing edge cases
* Fixed several plugin issues: installation failing on Windows with `EEXIST` error in OneDrive folders, marketplace blocking user-scope installs when a project-scope install exists, `CLAUDE_CODE_PLUGIN_CACHE_DIR` creating literal `~` directories, and `plugin.json` with marketplace-only fields failing to load
* Fixed feedback survey appearing too frequently in long sessions
* Fixed `--effort` CLI flag being reset by unrelated settings writes on startup
* Fixed backgrounded Ctrl+B queries losing their transcript or corrupting the new conversation after `/clear`
* Fixed `/clear` killing background agent/bash tasks — only foreground tasks are now cleared
* Fixed worktree isolation issues: Task tool resume not restoring cwd, and background task notifications missing `worktreePath` and `worktreeBranch`
* Fixed `/model` not displaying results when run while Claude is working
* Fixed digit keys selecting menu options instead of typing in plan mode permission prompt's text input
* Fixed sandbox permission issues: certain file write operations incorrectly allowed without prompting, and output redirections to allowlisted directories (like `/tmp/claude/`) prompting unnecessarily
* Fixed prompt cache invalidation in SDK `query()` calls, reducing input token costs up to 12x
* Fixed Escape key becoming unresponsive after cancelling a query
* Fixed double Ctrl+C not exiting when background agents or tasks are running
* Fixed team agents to inherit the leader's model
* Fixed "Always Allow" saving permission rules that never match again
* Fixed several hooks issues: `transcript_path` pointing to the wrong directory for resumed/forked sessions, agent `prompt` being silently deleted from settings.json on every settings write, PostToolUse block reason displaying twice, async hooks not receiving stdin with bash `read -r`, and validation error message showing an example that fails validation
* Fixed session crashes in Desktop/SDK when Read returned files containing U+2028/U+2029 characters
* Fixed terminal title being cleared on exit even when `CLAUDE_CODE_DISABLE_TERMINAL_TITLE` was set
* Fixed several permission rule matching issues: wildcard rules not matching commands with heredocs, embedded newlines, or no arguments; `sandbox.excludedCommands` failing with env var prefixes; "always allow" suggesting overly broad prefixes for nested CLI tools; and deny rules not applying to all command forms
* Fixed oversized and truncated images from Bash data-URL output
* Fixed a crash when resuming sessions that contained Bedrock API errors
* Fixed intermittent "expected boolean, received string" validation errors on Edit, Bash, and Grep tool inputs
* Fixed multi-line session titles when forking from a conversation whose first message contained newlines
* Fixed queued messages not showing attached images, and images being lost when pressing ↑ to edit a queued message
* Fixed parallel tool calls where a failed Read/WebFetch/Glob would cancel its siblings — only Bash errors now cascade
* VSCode: Fixed scroll speed in integrated terminals not matching native terminals
* VSCode: Fixed Shift+Enter submitting input instead of inserting a newline for users with older keybindings

**2.1.71**

March 7, 2026

**Added**

* Added `/loop` command to run a prompt or slash command on a recurring interval (e.g. `/loop 5m check the deploy`)
* Added cron scheduling tools for recurring prompts within a session
* Added `voice:pushToTalk` keybinding to make the voice activation key rebindable in `keybindings.json` (default: space) — modifier+letter combos like `meta+k` have zero typing interference
* Added `fmt`, `comm`, `cmp`, `numfmt`, `expr`, `test`, `printf`, `getconf`, `seq`, `tsort`, and `pr` to the bash auto-approval allowlist

**Changed**

* Updated `/debug` to toggle debug logging on mid-session, since debug logs are no longer written by default
* Removed startup notification noise for unauthenticated org-registered claude.ai connectors

**Improved**

* Improved startup time by deferring native image processor loading to first use
* Improved bridge session reconnection to complete within seconds after laptop wake from sleep, instead of waiting up to 10 minutes
* Improved `/plugin uninstall` to disable project-scoped plugins in `.claude/settings.local.json` instead of modifying `.claude/settings.json`, so changes don't affect teammates
* Improved plugin-provided MCP server deduplication — servers that duplicate a manually-configured server (same command/URL) are now skipped, preventing duplicate connections and tool sets. Suppressions are shown in the `/plugin` menu.

**18 bug fixes**

* Fixed stdin freeze in long-running sessions where keystrokes stop being processed but the process stays alive
* Fixed a 5–8 second startup freeze for users with voice mode enabled, caused by CoreAudio initialization blocking the main thread after system wake
* Fixed startup UI freeze when many claude.ai proxy connectors refresh an expired OAuth token simultaneously
* Fixed forked conversations (`/fork`) sharing the same plan file, which caused plan edits in one fork to overwrite the other
* Fixed the Read tool putting oversized images into context when image processing failed, breaking subsequent turns in long image-heavy sessions
* Fixed false-positive permission prompts for compound bash commands containing heredoc commit messages
* Fixed plugin installations being lost when running multiple Claude Code instances
* Fixed claude.ai connectors failing to reconnect after OAuth token refresh
* Fixed claude.ai MCP connector startup notifications appearing for every org-configured connector instead of only previously connected ones
* Fixed background agent completion notifications missing the output file path, which made it difficult for parent agents to recover agent results after context compaction
* Fixed duplicate output in Bash tool error messages when commands exit with non-zero status
* Fixed Chrome extension auto-detection getting permanently stuck on "not installed" after running on a machine without local Chrome
* Fixed `/plugin marketplace update` failing with merge conflicts when the marketplace is pinned to a branch/tag ref
* Fixed `/plugin marketplace add owner/repo@ref` incorrectly parsing `@` — previously only `#` worked as a ref separator, causing undiagnosable errors with `strictKnownMarketplaces`
* Fixed duplicate entries in `/permissions` Workspace tab when the same directory is added with and without a trailing slash
* Fixed `--print` hanging forever when team agents are configured — the exit loop no longer waits on long-lived `in_process_teammate` tasks
* Fixed "❯ Tool loaded." appearing in the REPL after every `ToolSearch` call
* Fixed prompting for `cd <cwd> && git ...` on Windows when the model uses a mingw-style path

**2.1.70**

March 6, 2026

**Added**

* \[VSCode] Added spark icon in VS Code activity bar that lists all Claude Code sessions, with sessions opening as full editors
* \[VSCode] Added full markdown document view for plans in VS Code, with support for adding comments to provide feedback
* \[VSCode] Added native MCP server management dialog — use `/mcp` in the chat panel to enable/disable servers, reconnect, and manage OAuth authentication without switching to the terminal

**Changed**

* Reduced prompt input re-renders during turns by \~74%
* Reduced startup memory by \~426KB for users without custom CA certificates
* Reduced Remote Control `/poll` rate to once per 10 minutes while connected (was 1–2s), cutting server load \~300×. Reconnection is unaffected — transport loss immediately wakes fast polling.

**Improved**

* Improved error message when microphone captures silence to distinguish from "no speech detected"
* Improved compaction to preserve images in the summarizer request, allowing prompt cache reuse for faster and cheaper compaction
* Improved `/rename` to work while Claude is processing, instead of being silently queued

**20 bug fixes**

* Fixed API 400 errors when using `ANTHROPIC_BASE_URL` with a third-party gateway — tool search now correctly detects proxy endpoints and disables `tool_reference` blocks
* Fixed `API Error: 400 This model does not support the effort parameter` when using custom Bedrock inference profiles or other model identifiers not matching standard Claude naming patterns
* Fixed empty model responses immediately after `ToolSearch` — the server renders tool schemas with system-prompt-style tags at the prompt tail, which could confuse models into stopping early
* Fixed prompt-cache bust when an MCP server with `instructions` connects after the first turn
* Fixed Enter inserting a newline instead of submitting when typing over a slow SSH connection
* Fixed clipboard corrupting non-ASCII text (CJK, emoji) on Windows/WSL by using PowerShell `Set-Clipboard`
* Fixed extra VS Code windows opening at startup on Windows when running from the VS Code integrated terminal
* Fixed voice mode failing on Windows native binary with "native audio module could not be loaded"
* Fixed push-to-talk not activating on session start when `voiceEnabled: true` was set in settings
* Fixed markdown links containing `#NNN` references incorrectly pointing to the current repository instead of the linked URL
* Fixed repeated "Model updated to Opus 4.6" notification when a project's `.claude/settings.json` has a legacy Opus model string pinned
* Fixed plugins showing as inaccurately installed in `/plugin`
* Fixed plugins showing "not found in marketplace" errors on fresh startup by auto-refreshing after marketplace installation
* Fixed `/security-review` command failing with `unknown option merge-base` on older git versions
* Fixed `/color` command having no way to reset back to the default color — `/color default`, `/color gray`, `/color reset`, and `/color none` now restore the default
* Fixed a performance regression in the `AskUserQuestion` preview dialog that re-ran markdown rendering on every keystroke in the notes input
* Fixed feature flags read during early startup never refreshing their disk cache, causing stale values to persist across sessions
* Fixed `permissions.defaultMode` settings values other than `acceptEdits` or `plan` being applied in Claude Code Remote environments — they are now ignored
* Fixed skill listing being re-injected on every `--resume` (\~600 tokens saved per resume)
* Fixed teleport marker not rendering in VS Code teleported sessions

**2.1.69**

March 5, 2026

**Added**

* Added the `/claude-api` skill for building applications with the Claude API and Anthropic SDK
* Added Ctrl+U on an empty bash prompt (`!`) to exit bash mode, matching `escape` and `backspace`
* Added numeric keypad support for selecting options in Claude's interview questions (previously only the number row above QWERTY worked)
* Added optional name argument to `/remote-control` and `claude remote-control` (`/remote-control My Project` or `--name "My Project"`) to set a custom session title visible in claude.ai/code
* Added Voice STT support for 10 new languages (20 total) — Russian, Polish, Turkish, Dutch, Ukrainian, Greek, Czech, Danish, Swedish, Norwegian
* Added effort level display (e.g., "with low effort") to the logo and spinner, making it easier to see which effort setting is active
* Added agent name display in terminal title when using `claude --agent`
* Added `sandbox.enableWeakerNetworkIsolation` setting (macOS only) to allow Go programs like `gh`, `gcloud`, and `terraform` to verify TLS certificates when using a custom MITM proxy with `httpProxyPort`
* Added `includeGitInstructions` setting (and `CLAUDE_CODE_DISABLE_GIT_INSTRUCTIONS` env var) to remove built-in commit and PR workflow instructions from Claude's system prompt
* Added `/reload-plugins` command to activate pending plugin changes without restarting
* Added a one-time startup prompt suggesting Claude Code Desktop on macOS and Windows (max 3 showings, dismissible)
* Added `${CLAUDE_SKILL_DIR}` variable for skills to reference their own directory in SKILL.md content
* Added `InstructionsLoaded` hook event that fires when CLAUDE.md or `.claude/rules/*.md` files are loaded into context
* Added `agent_id` (for subagents) and `agent_type` (for subagents and `--agent`) to hook events
* Added `worktree` field to status line hook commands with name, path, branch, and original repo directory when running in a `--worktree` session
* Added `pluginTrustMessage` in managed settings to append organization-specific context to the plugin trust warning shown before installation
* Added policy limit fetching (e.g., remote control restrictions) for Team plan OAuth users, not just Enterprise
* Added `pathPattern` to `strictKnownMarketplaces` for regex-matching file/directory marketplace sources alongside `hostPattern` restrictions
* Added plugin source type `git-subdir` to point to a subdirectory within a git repo
* Added `oauth.authServerMetadataUrl` config option for MCP servers to specify a custom OAuth metadata discovery URL when standard discovery fails
* \[VSCode] Added compaction display as a collapsible "Compacted chat" card with the summary inside

**Changed**

* Reduced baseline memory by \~16MB by deferring Yoga WASM preloading
* Reduced memory footprint for SDK and CCR sessions using stream-json output
* Reduced memory usage when resuming large sessions (including compacted history)
* Reduced token usage on multi-agent tasks with more concise subagent final reports
* Changed Sonnet 4.5 users on Pro/Max/Team Premium to be automatically migrated to Sonnet 4.6
* Changed the `/resume` picker to show your most recent prompt instead of the first one. This also resolves some titles appearing as `(session)`.
* Changed claude.ai MCP connector failures to show a notification instead of silently disappearing from the tool list
* Changed example command suggestions to be generated deterministically instead of calling Haiku
* Changed resuming after compaction to no longer produce a preamble recap before continuing
* \[SDK] Changed task creation to no longer require the `activeForm` field — the spinner falls back to the task subject
* \[VSCode] The permission mode picker now respects `permissions.disableBypassPermissionsMode` from your effective Claude Code settings (including managed/policy settings) — when set to `disable`, bypass permissions mode is hidden from the picker

**13 improvements**

* Improved spinner performance by isolating the 50ms animation loop from the surrounding shell, reducing render and CPU overhead during turns
* Improved UI rendering performance in native binaries with React Compiler
* Improved `--worktree` startup by eliminating a git subprocess on the startup path
* Improved macOS startup by eliminating redundant settings-file reloads when managed settings resolve
* Improved macOS startup for Claude.ai enterprise/team users by skipping an unnecessary keychain lookup
* Improved MCP `-p` startup by pipelining claude.ai config fetch with local connections and using a concurrency pool instead of sequential batching
* Improved voice startup by removing imperceptible warmup pulse animations that were causing re-render stutter
* Improved MCP binary content handling: tools returning PDFs, Office documents, or audio now save decoded bytes to disk with the correct file extension instead of dumping raw base64 into the conversation context. WebFetch also saves binary responses alongside its summary.
* Improved memory usage in long sessions by stabilizing `onSubmit` across message updates
* Improved LSP tool rendering and memory context building to no longer read entire files
* Improved session upload and memory sync to avoid reading large files into memory before size/binary checks
* Improved file operation performance by avoiding reading file contents for existence checks (6 sites)
* Improved documentation to clarify that `--append-system-prompt-file` and `--system-prompt-file` work in interactive mode (the docs previously said print mode only)

**58 bug fixes**

* Fixed a security issue where nested skill discovery could load skills from gitignored directories like `node_modules`
* Fixed trust dialog silently enabling all `.mcp.json` servers on first run. You'll now see the per-server approval dialog as expected
* Fixed `claude remote-control` crashing immediately on npm installs with "bad option: --sdk-url" (anthropics/claude-code#28334)
* Fixed `--model claude-opus-4-0` and `--model claude-opus-4-1` resolving to deprecated Opus versions instead of current
* Fixed macOS keychain corruption when using multiple OAuth MCP servers. Large OAuth metadata blobs could overflow the `security -i` stdin buffer, silently leaving stale credentials behind and causing repeated `/login` prompts.
* Fixed `.credentials.json` losing `subscriptionType` (showing "Claude API" instead of "Claude Pro"/"Claude Max") when the profile endpoint transiently fails during token refresh (anthropics/claude-code#30185)
* Fixed ghost dotfiles (`.bashrc`, `HEAD`, etc.) appearing as untracked files in the working directory after sandboxed Bash commands on Linux
* Fixed Shift+Enter printing `[27;2;13~` instead of inserting a newline in Ghostty over SSH
* Fixed stash (Ctrl+S) being cleared when submitting a message while Claude is working
* Fixed ctrl+o (transcript toggle) freezing for many seconds in long sessions with lots of file edits
* Fixed plan mode feedback input not supporting multi-line text entry (backslash+Enter and Shift+Enter now insert newlines)
* Fixed cursor not moving down into blank lines at the top of the input box
* Fixed `/stats` crash when transcript files contain entries with missing or malformed timestamps
* Fixed a brief hang after a streaming error on long sessions (the transcript was being fully rewritten to drop one line; it is now truncated in place)
* Fixed `--setting-sources user` not blocking dynamically discovered project skills
* Fixed duplicate CLAUDE.md, slash commands, agents, and rules when running from a worktree nested inside its main repo (e.g. `claude -w`)
* Fixed plugin Stop/SessionEnd/etc hooks not firing after any `/plugin` operation
* Fixed plugin hooks being silently dropped when two plugins use the same `${CLAUDE_PLUGIN_ROOT}/...` command template
* Fixed memory leak in long-running SDK/CCR sessions where conversation messages were retained unnecessarily
* Fixed API 400 errors in forked agents (autocompact, summarization) when resuming sessions that were interrupted mid-tool-batch
* Fixed "unexpected tool_use_id found in tool_result blocks" error when resuming conversations that start with an orphaned tool result
* Fixed teammates accidentally spawning nested teammates via the Agent tool's `name` parameter
* Fixed `CLAUDE_CODE_MAX_OUTPUT_TOKENS` being ignored during conversation compaction
* Fixed `/compact` summary rendering as a user bubble in SDK consumers (Claude Code Remote web UI, VSCode extension)
* Fixed voice space bar getting stuck after a failed voice activation (module loading race, feature flags not yet fetched)
* Fixed worktree file copy on Windows
* Fixed global `.claude` folder detection on Windows
* Fixed symlink bypass where writing new files through a symlinked parent directory could escape the working directory in `acceptEdits` mode
* Fixed sandbox prompting users to approve non-allowed domains when `allowManagedDomainsOnly` is enabled in managed settings — non-allowed domains are now blocked automatically with no bypass
* Fixed interactive tools (e.g., `AskUserQuestion`) being silently auto-allowed when listed in a skill's allowed-tools, bypassing the permission prompt and running with empty answers
* Fixed multi-GB memory spike when committing with large untracked binary files in the working tree
* Fixed Escape not interrupting a running turn when the input box has draft text. Use Up arrow to pull queued messages back for editing, or Ctrl+U to clear the input line.
* Fixed Android app crash when running local slash commands (`/voice`, `/cost`) in Remote Control sessions
* Fixed a memory leak where old message array versions accumulated in React Compiler `memoCache` over long sessions
* Fixed a memory leak where REPL render scopes accumulated over long sessions (\~35MB over 1000 turns)
* Fixed memory retention in in-process teammates where the parent's full conversation history was pinned for the teammate's lifetime, preventing GC after `/clear` or auto-compact
* Fixed a memory leak in interactive mode where hook events could accumulate unboundedly during long sessions
* Fixed hang when `--mcp-config` points to a corrupted file
* Fixed slow startup when many skills/plugins are installed
* Fixed `cd <outside-dir> && <cmd>` permission prompt to surface the chained command instead of only showing "Yes, allow reading from `<dir>`/"
* Fixed conditional `.claude/rules/*.md` files (with `paths:` frontmatter) and nested CLAUDE.md files not loading in print mode (`claude -p`)
* Fixed `/clear` not fully clearing all session caches, reducing memory retention in long sessions
* Fixed terminal flicker caused by animated elements at the scrollback boundary
* Fixed UI frame drops on macOS when using MCP servers with OAuth (regression from 2.1.x)
* Fixed occasional frame stalls during typing caused by synchronous debug log flushes
* Fixed `TeammateIdle` and `TaskCompleted` hooks to support `{"continue": false, "stopReason": "..."}` to stop the teammate, matching `Stop` hook behavior
* Fixed `WorktreeCreate` and `WorktreeRemove` plugin hooks being silently ignored
* Fixed skill descriptions with colons (e.g., "Triggers include: X, Y, Z") failing to load from SKILL.md frontmatter
* Fixed project skills without a `description:` frontmatter field not appearing in Claude's available skills list
* Fixed `/context` showing identical token counts for all MCP tools from a server
* Fixed literal `nul` file creation on Windows when the model uses CMD-style `2>nul` redirection in Git Bash
* Fixed extra blank lines appearing below each tool call in the expanded subagent transcript view (Ctrl+O)
* Fixed Tab/arrow keys not cycling Settings tabs when `/config` search box is focused but empty
* Fixed service key OAuth sessions (CCR containers) spamming `[ERROR]` logs with 403s from profile-scoped endpoints
* Fixed inconsistent color for "Remote Control active" status indicator
* Fixed Voice waveform cursor covering the first suffix letter when dictating mid-input
* Fixed Voice input showing all 5 spaces during warmup instead of capping at \~2 (aligning with the "keep holding…" hint)
* \[VSCode] Fixed RTL text (Arabic, Hebrew, Persian) rendering reversed in the chat panel (regression in v2.1.63)

**2.1.68**

March 4, 2026

* Opus 4.6 now defaults to medium effort for Max and Team subscribers. Medium effort works well for most tasks — it's the sweet spot between speed and thoroughness. You can change this anytime with `/model`
* Re-introduced the "ultrathink" keyword to enable high effort for the next turn
* Removed Opus 4 and 4.1 from Claude Code on the first-party API — users with these models pinned are automatically moved to Opus 4.6

**2.1.66**

March 4, 2026

* Reduced spurious error logging

**2.1.63**

February 28, 2026

**Added**

* Added `/simplify` and `/batch` bundled slash commands
* Added `ENABLE_CLAUDEAI_MCP_SERVERS=false` env var to opt out from making claude.ai MCP servers available
* Added HTTP hooks, which can POST JSON to a URL and receive JSON instead of running a shell command
* Added manual URL paste fallback during MCP OAuth authentication. If the automatic localhost redirect doesn't work, you can paste the callback URL to complete authentication.
* Added "Always copy full response" option to the `/copy` picker. When selected, future `/copy` commands will skip the code block picker and copy the full response directly.
* VSCode: Added session rename and remove actions to the sessions list

**Changed**

* Project configs & auto memory now shared across git worktrees of the same repository

**Improved**

* Improved `/model` command to show the currently active model in the slash command menu
* Improved memory usage in long sessions with subagents by stripping heavy progress message payloads during context compaction

**17 bug fixes**

* Fixed local slash command output like /cost appearing as user-sent messages instead of system messages in the UI
* Fixed listener leak in bridge polling loop
* Fixed listener leak in MCP OAuth flow cleanup
* Fixed memory leak when navigating hooks configuration menu
* Fixed listener leak in interactive permission handler during auto-approvals
* Fixed file count cache ignoring glob ignore patterns
* Fixed memory leak in bash command prefix cache
* Fixed MCP tool/resource cache leak on server reconnect
* Fixed IDE host IP detection cache incorrectly sharing results across ports
* Fixed WebSocket listener leak on transport reconnect
* Fixed memory leak in git root detection cache that could cause unbounded growth in long-running sessions
* Fixed memory leak in JSON parsing cache that grew unbounded over long sessions
* VSCode: Fixed remote sessions not appearing in conversation history
* Fixed a race condition in the REPL bridge where new messages could arrive at the server interleaved with historical messages during the initial connection flush, causing message ordering issues.
* Fixed memory leak where long-running teammates retained all messages in AppState even after conversation compaction
* Fixed a memory leak where MCP server fetch caches were not cleared on disconnect, causing growing memory usage with servers that reconnect frequently
* Fixed `/clear` not resetting cached skills, which could cause stale skill content to persist in the new conversation

**2.1.62**

February 27, 2026

* Fixed prompt suggestion cache regression that reduced cache hit rates

**2.1.61**

February 26, 2026

* Fixed concurrent writes corrupting config file on Windows

**2.1.59**

February 26, 2026

* Claude automatically saves useful context to auto-memory. Manage with /memory
* Added `/copy` command to show an interactive picker when code blocks are present, allowing selection of individual code blocks or the full response.
* Improved "always allow" prefix suggestions for compound bash commands (e.g. `cd /tmp && git fetch && git push`) to compute smarter per-subcommand prefixes instead of treating the whole command as one
* Improved ordering of short task lists
* Improved memory usage in multi-agent sessions by releasing completed subagent task state
* Fixed MCP OAuth token refresh race condition when running multiple Claude Code instances simultaneously
* Fixed shell commands not showing a clear error message when the working directory has been deleted
* Fixed config file corruption that could wipe authentication when multiple Claude Code instances ran simultaneously

**2.1.58**

February 25, 2026

* Expand Remote Control to more users

**2.1.56**

February 25, 2026

* VS Code: Fixed another cause of "command 'claude-vscode.editor.openLast' not found" crashes

**2.1.55**

February 25, 2026

* Fixed BashTool failing on Windows with EINVAL error

**2.1.53**

February 25, 2026

* Fixed a UI flicker where user input would briefly disappear after submission before the message rendered
* Fixed bulk agent kill (ctrl+f) to send a single aggregate notification instead of one per agent, and to properly clear the command queue
* Fixed graceful shutdown sometimes leaving stale sessions when using Remote Control by parallelizing teardown network calls
* Fixed `--worktree` sometimes being ignored on first launch
* Fixed a panic ("switch on corrupted value") on Windows
* Fixed a crash that could occur when spawning many processes on Windows
* Fixed a crash in the WebAssembly interpreter on Linux x64 & Windows x64
* Fixed a crash that sometimes occurred after 2 minutes on Windows ARM64

**2.1.52**

February 24, 2026

* VS Code: Fixed extension crash on Windows ("command 'claude-vscode.editor.openLast' not found")

**2.1.51**

February 24, 2026

**Added**

* Added `claude remote-control` subcommand for external builds, enabling local environment serving for all users.
* Added support for custom npm registries and specific version pinning when installing plugins from npm sources
* Added `CLAUDE_CODE_ACCOUNT_UUID`, `CLAUDE_CODE_USER_EMAIL`, and `CLAUDE_CODE_ORGANIZATION_UUID` environment variables for SDK callers to provide account info synchronously, eliminating a race condition where early telemetry events lacked account metadata.

**Changed**

* Updated plugin marketplace default git timeout from 30s to 120s and added `CLAUDE_CODE_PLUGIN_GIT_TIMEOUT_MS` to configure.
* BashTool now skips login shell (`-l` flag) by default when a shell snapshot is available, improving command execution performance. Previously this required setting `CLAUDE_BASH_NO_LOGIN=true`.
* Tool results larger than 50K characters are now persisted to disk (previously 100K). This reduces context window usage and improves conversation longevity.
* The `/model` picker now shows human-readable labels (e.g., "Sonnet 4.5") instead of raw model IDs for pinned model versions, with an upgrade hint when a newer version is available.
* Managed settings can now be set via macOS plist or Windows Registry. Learn more at [https://code.claude.com/docs/en/settings#settings-files](https://code.claude.com/docs/en/settings#settings-files)

**Fixed**

* Fixed a security issue where `statusLine` and `fileSuggestion` hook commands could execute without workspace trust acceptance in interactive mode.
* Fixed a bug where duplicate `control_response` messages (e.g. from WebSocket reconnects) could cause API 400 errors by pushing duplicate assistant messages into the conversation.
* Fixed slash command autocomplete crashing when a plugin's SKILL.md description is a YAML array or other non-string type

**2.1.50**

February 20, 2026

**Added**

* Added support for `startupTimeout` configuration for LSP servers
* Added `WorktreeCreate` and `WorktreeRemove` hook events, enabling custom VCS setup and teardown when agent worktree isolation creates or removes worktrees.
* Added support for `isolation: worktree` in agent definitions, allowing agents to declaratively run in isolated git worktrees.
* Added `claude agents` CLI command to list all configured agents
* Added `CLAUDE_CODE_DISABLE_1M_CONTEXT` environment variable to disable 1M context window support
* VSCode: Added `/extra-usage` command support in VS Code sessions

**Changed**

* `CLAUDE_CODE_SIMPLE` mode now also disables MCP tools, attachments, hooks, and CLAUDE.md file loading for a fully minimal experience.
* Opus 4.6 (fast mode) now includes the full 1M context window

**Improved**

* Improved memory usage during long sessions by clearing internal caches after compaction
* Improved memory usage during long sessions by clearing large tool results after they have been processed
* Improved startup performance for headless mode (`-p` flag) by deferring Yoga WASM and UI component imports

**14 bug fixes**

* Fixed a bug where resumed sessions could be invisible when the working directory involved symlinks, because the session storage path was resolved at different times during startup. Also fixed session data loss on SSH disconnect by flushing session data before hooks and analytics in the graceful shutdown sequence.
* Linux: Fixed native modules not loading on systems with glibc older than 2.30 (e.g., RHEL 8)
* Fixed memory leak in agent teams where completed teammate tasks were never garbage collected from session state
* Fixed `CLAUDE_CODE_SIMPLE` to fully strip down skills, session memory, custom agents, and CLAUDE.md token counting
* Fixed `/mcp reconnect` freezing the CLI when given a server name that doesn't exist
* Fixed memory leak where completed task state objects were never removed from AppState
* Fixed bug where MCP tools were not discovered when tool search is enabled and a prompt is passed in as a launch argument
* Fixed a memory leak where LSP diagnostic data was never cleaned up after delivery, causing unbounded memory growth in long sessions
* Fixed a memory leak where completed task output was not freed from memory, reducing memory usage in long sessions with many tasks
* Fixed prompt suggestion cache regression that reduced cache hit rates
* Fixed unbounded memory growth in long sessions by capping file history snapshots
* Fixed memory leak where TaskOutput retained recent lines after cleanup
* Fixed memory leak in CircularBuffer where cleared items were retained in the backing array
* Fixed memory leak in shell command execution where ChildProcess and AbortController references were retained after cleanup

**2.1.49**

February 19, 2026

**Added**

* Added `--worktree` (`-w`) flag to start Claude in an isolated git worktree
* Added Ctrl+F keybinding to kill background agents (two-press confirmation)
* Added `ConfigChange` hook event that fires when configuration files change during a session, enabling enterprise security auditing and optional blocking of settings changes.

**Changed**

* Subagents support `isolation: "worktree"` for working in a temporary git worktree
* Agent definitions support `background: true` to always run as a background task
* Plugins can ship `settings.json` for default configuration
* Simple mode (`CLAUDE_CODE_SIMPLE`) now includes the file edit tool in addition to the Bash tool, allowing direct file editing in simple mode.
* Permission suggestions are now populated when safety checks trigger an ask response, enabling SDK consumers to display permission options
* Sonnet 4.5 with 1M context is being removed from the Max plan in favor of our frontier Sonnet 4.6 model, which now has 1M context. Please switch in /model.
* SDK model info now includes `supportsEffort`, `supportedEffortLevels`, and `supportsAdaptiveThinking` fields so consumers can discover model capabilities.

**7 improvements**

* Improved MCP OAuth authentication with step-up auth support and discovery caching, reducing redundant network requests during server connections
* Improved performance in non-interactive mode (`-p`) by skipping unnecessary API calls during startup
* Improved performance by caching authentication failures for HTTP and SSE MCP servers, avoiding repeated connection attempts to servers requiring auth
* Improved startup performance by caching MCP auth failures to avoid redundant connection attempts
* Improved startup performance by reducing HTTP calls for analytics token counting
* Improved startup performance by batching MCP tool token counting into a single API call
* Improved permission prompts for path safety and working directory blocks to show the reason for the restriction instead of a bare prompt with no context

**10 bug fixes**

* Fixed file-not-found errors to suggest corrected paths when the model drops the repo folder
* Fixed Ctrl+C and ESC being silently ignored when background agents are running and the main thread is idle. Pressing twice within 3 seconds now kills all background agents.
* Fixed prompt suggestion cache regression that reduced cache hit rates.
* Fixed `plugin enable` and `plugin disable` to auto-detect the correct scope when `--scope` is not specified, instead of always defaulting to user scope
* Fixed verbose mode not updating thinking block display when toggled via `/config` — memo comparators now correctly detect verbose changes
* Fixed unbounded WASM memory growth during long sessions by periodically resetting the tree-sitter parser
* Fixed potential rendering issues caused by stale yoga layout references
* Fixed unbounded memory growth during long-running sessions caused by Yoga WASM linear memory never shrinking
* Fixed `disableAllHooks` setting to respect managed settings hierarchy — non-managed settings can no longer disable managed hooks set by policy (#26637)
* Fixed `--resume` session picker showing raw XML tags for sessions that start with commands like `/clear`. Now correctly falls through to the session ID fallback.

**2.1.47**

February 18, 2026

**Added**

* Added `last_assistant_message` field to Stop and SubagentStop hook inputs, providing the final assistant response text so hooks can access it without parsing transcript files.
* Added `chat:newline` keybinding action for configurable multi-line input (anthropics/claude-code#26075)
* Added `added_dirs` to the statusline JSON `workspace` section, exposing directories added via `/add-dir` to external scripts (anthropics/claude-code#26096)

**Changed**

* Search patterns in collapsed tool results are now displayed in quotes for clarity
* Use `ctrl+f` to kill all background agents instead of double-pressing ESC. Background agents now continue running when you press ESC to cancel the main thread, giving you more control over agent lifecycle.
* Simplified teammate navigation to use only Shift+Down (with wrapping) instead of both Shift+Up and Shift+Down.
* Increased initial session count in resume picker from 10 to 50 for faster session discovery (anthropics/claude-code#26123)
* Moved config backup files from home directory root to `~/.claude/backups/` to reduce home directory clutter (anthropics/claude-code#26130)
* The `/rename` command now updates the terminal tab title by default (anthropics/claude-code#25789)

**6 improvements**

* Improved VS Code plan preview: auto-updates as Claude iterates, enables commenting only when the plan is ready for review, and keeps the preview open when rejecting so Claude can revise.
* Improved memory usage in long-running sessions by releasing API stream buffers, agent context, and skill state after use
* Improved startup performance by deferring SessionStart hook execution, reducing time-to-interactive by \~500ms.
* Improved performance of `@` file mentions - file suggestions now appear faster by pre-warming the index on startup and using session-based caching with background refresh.
* Improved memory usage by trimming agent task message history after tasks complete
* Improved memory usage during long agent sessions by eliminating O(n²) message accumulation in progress updates

**53 bug fixes**

* Fixed FileWriteTool line counting to preserve intentional trailing blank lines instead of stripping them with `trimEnd()`.
* Fixed Windows terminal rendering bugs caused by `os.EOL` (`\r\n`) in display code — line counts now show correct values instead of always showing 1 on Windows.
* Fixed a bug where bold and colored text in markdown output could shift to the wrong characters on Windows due to `\r\n` line endings.
* Fixed compaction failing when conversation contains many PDF documents by stripping document blocks alongside images before sending to the compaction API (anthropics/claude-code#26188)
* Fixed an issue where bash tool output was silently discarded on Windows when using MSYS2 or Cygwin shells.
* Fixed the bash permission classifier to validate that returned match descriptions correspond to actual input rules, preventing hallucinated descriptions from incorrectly granting permissions
* Fixed user-defined agents only loading one file on NFS/FUSE filesystems that report zero inodes (anthropics/claude-code#26044)
* Fixed plugin agent skills silently failing to load when referenced by bare name instead of fully-qualified plugin name (anthropics/claude-code#25834)
* Windows: Fixed CWD tracking temp files never being cleaned up, causing them to accumulate indefinitely (anthropics/claude-code#17600)
* Fixed API 400 errors ("thinking blocks cannot be modified") that occurred in sessions with concurrent agents, caused by interleaved streaming content blocks preventing proper message merging.
* Fixed an issue where a single file write/edit error would abort all other parallel file write/edit operations. Independent file mutations now complete even when a sibling fails.
* Fixed custom session titles set via `/rename` being lost after resuming a conversation (anthropics/claude-code#23610)
* Fixed collapsed read/search hint text overflowing on narrow terminals by truncating from the start.
* Fixed an issue where bash commands with backslash-newline continuation lines (e.g., long commands split across multiple lines with `\`) would produce spurious empty arguments, potentially breaking command execution.
* Fixed built-in slash commands (`/help`, `/model`, `/compact`, etc.) being hidden from the autocomplete dropdown when many user skills are installed (anthropics/claude-code#22020)
* Fixed MCP servers not appearing in the MCP Management Dialog after deferred loading
* Fixed session name persisting in status bar after `/clear` command (anthropics/claude-code#26082)
* Fixed crash when a skill's `name` or `description` in SKILL.md frontmatter is a bare number (e.g., `name: 3000`) — the value is now properly coerced to a string (anthropics/claude-code#25837)
* Fixed /resume silently dropping sessions when the first message exceeds 16KB or uses array-format content (anthropics/claude-code#25721)
* Fixed `claude doctor` misclassifying mise and asdf-managed installations as native installs (anthropics/claude-code#26033)
* Fixed zsh heredoc failing with "read-only file system" error in sandboxed commands (anthropics/claude-code#25990)
* Fixed agent progress indicator showing inflated tool use count (anthropics/claude-code#26023)
* Fixed image pasting not working on WSL2 systems where Windows copies images as BMP format (anthropics/claude-code#25935)
* Fixed background agent results returning raw transcript data instead of the agent's final answer (anthropics/claude-code#26012)
* Fixed Warp terminal incorrectly prompting for Shift+Enter setup when it supports it natively (anthropics/claude-code#25957)
* Fixed CJK wide characters causing misaligned timestamps and layout elements in the TUI (anthropics/claude-code#26084)
* Fixed custom agent `model` field in `.claude/agents/*.md` being ignored when spawning team teammates (anthropics/claude-code#26064)
* Fixed plan mode being lost after context compaction, causing the model to switch from planning to implementation mode (anthropics/claude-code#26061)
* Fixed `alwaysThinkingEnabled: true` in settings.json not enabling thinking mode on Bedrock and Vertex providers (anthropics/claude-code#26074)
* Fixed `tool_decision` OTel telemetry event not being emitted in headless/SDK mode (anthropics/claude-code#26059)
* Fixed session name being lost after context compaction — renamed sessions now preserve their custom title through compaction (anthropics/claude-code#26121)
* Windows: fixed worktree session matching when drive letter casing differs (anthropics/claude-code#26123)
* Fixed `/resume <session-id>` failing to find sessions whose first message exceeds 16KB (anthropics/claude-code#25920)
* Fixed "Always allow" on multiline bash commands creating invalid permission patterns that corrupt settings (anthropics/claude-code#25909)
* Fixed React crash (error #31) when a skill's `argument-hint` in SKILL.md frontmatter uses YAML sequence syntax (e.g., `[topic: foo | bar]`) — the value is now properly coerced to a string (anthropics/claude-code#25826)
* Fixed crash when using `/fork` on sessions that used web search — null entries in search results from transcript deserialization are now handled gracefully (anthropics/claude-code#25811)
* Fixed read-only git commands triggering FSEvents file watcher loops on macOS by adding --no-optional-locks flag (anthropics/claude-code#25750)
* Fixed custom agents and skills not being discovered when running from a git worktree — project-level `.claude/agents/` and `.claude/skills/` from the main repository are now included (anthropics/claude-code#25816)
* Fixed non-interactive subcommands like `claude doctor` and `claude plugin validate` being blocked inside nested Claude sessions (anthropics/claude-code#25803)
* Windows: Fixed the same CLAUDE.md file being loaded twice when drive letter casing differs between paths (anthropics/claude-code#25756)
* Fixed inline code spans in markdown being incorrectly parsed as bash commands (anthropics/claude-code#25792)
* Fixed teammate spinners not respecting custom spinnerVerbs from settings (anthropics/claude-code#25748)
* Fixed shell commands permanently failing after a command deletes its own working directory (anthropics/claude-code#26136)
* Fixed hooks (PreToolUse, PostToolUse) silently failing to execute on Windows by using Git Bash instead of cmd.exe (anthropics/claude-code#25981)
* Fixed LSP `findReferences` and other location-based operations returning results from gitignored files (e.g., `node_modules/`, `venv/`) (anthropics/claude-code#26051)
* Fixed sessions with large first prompts (>16KB) disappearing from the /resume list (anthropics/claude-code#26140)
* Fixed shell functions with double-underscore prefixes (e.g., `__git_ps1`) not being preserved across shell sessions (anthropics/claude-code#25824)
* Fixed spinner showing "0 tokens" counter before any tokens have been received (anthropics/claude-code#26105)
* VSCode: Fixed conversation messages appearing dimmed while the AskUserQuestion dialog is open (anthropics/claude-code#26078)
* Fixed background tasks failing in git worktrees due to remote URL resolution reading from worktree-specific gitdir instead of the main repository config (anthropics/claude-code#26065)
* Fixed Right Alt key leaving visible `[25~` escape sequence residue in the input field on Windows/Git Bash terminals (anthropics/claude-code#25943)
* Fixed Edit tool silently corrupting Unicode curly quotes (\u201c\u201d \u2018\u2019) by replacing them with straight quotes when making edits (anthropics/claude-code#26141)
* Fixed OSC 8 hyperlinks only being clickable on the first line when link text wraps across multiple terminal lines.

**2.1.46**

February 18, 2026

* Fixed orphaned CC processes after terminal disconnect on macOS
* Added support for using claude.ai MCP connectors in Claude Code

**2.1.45**

February 17, 2026

**Added**

* Added support for Claude Sonnet 4.6
* Added support for reading `enabledPlugins` and `extraKnownMarketplaces` from `--add-dir` directories
* Added `spinnerTipsOverride` setting to customize spinner tips — configure `tips` with an array of custom tip strings, and optionally set `excludeDefault: true` to show only your custom tips instead of the built-in ones
* Added `SDKRateLimitInfo` and `SDKRateLimitEvent` types to the SDK, enabling consumers to receive rate limit status updates including utilization, reset times, and overage information

**Improved**

* Improved startup performance by removing eager loading of session history for stats caching
* Improved memory usage for shell commands that produce large output — RSS no longer grows unboundedly with command output size
* Improved collapsed read/search groups to show the current file or search pattern being processed beneath the summary line while active
* \[VSCode] Improved permission destination choice (project/user/session) to persist across sessions

**7 bug fixes**

* Fixed Agent Teams teammates failing on Bedrock, Vertex, and Foundry by propagating API provider environment variables to tmux-spawned processes (anthropics/claude-code#23561)
* Fixed sandbox "operation not permitted" errors when writing temporary files on macOS by using the correct per-user temp directory (anthropics/claude-code#21654)
* Fixed Task tool (backgrounded agents) crashing with a `ReferenceError` on completion (anthropics/claude-code#22087)
* Fixed autocomplete suggestions not being accepted on Enter when images are pasted in the input
* Fixed skills invoked by subagents incorrectly appearing in main session context after compaction
* Fixed excessive `.claude.json.backup` files accumulating on every startup
* Fixed plugin-provided commands, agents, and hooks not being available immediately after installation without requiring a restart

**2.1.44**

February 16, 2026

* Fixed ENAMETOOLONG errors for deeply-nested directory paths
* Fixed auth refresh errors

**2.1.43**

February 16, 2026

* Fixed AWS auth refresh hanging indefinitely by adding a 3-minute timeout
* Fixed spurious warnings for non-agent markdown files in `.claude/agents/` directory
* Fixed structured-outputs beta header being sent unconditionally on Vertex/Bedrock

**2.1.42**

February 13, 2026

* Improved startup performance by deferring Zod schema construction
* Improved prompt cache hit rates by moving date out of system prompt
* Added one-time Opus 4.6 effort callout for eligible users
* Fixed /resume showing interrupt messages as session titles
* Fixed image dimension limit errors to suggest /compact

**2.1.41**

February 13, 2026

**Added**

* Added guard against launching Claude Code inside another Claude Code session
* Added `speed` attribute to OTel events and trace spans for fast mode visibility
* Added `claude auth login`, `claude auth status`, and `claude auth logout` CLI subcommands
* Added Windows ARM64 (win32-arm64) native binary support

**Improved**

* Improved model error messages for Bedrock/Vertex/Foundry users with fallback suggestions
* Improved `/rename` to auto-generate session name from conversation context when called without arguments
* Improved narrow terminal layout for prompt footer

**15 bug fixes**

* Fixed Agent Teams using wrong model identifier for Bedrock, Vertex, and Foundry customers
* Fixed a crash when MCP tools return image content during streaming
* Fixed /resume session previews showing raw XML tags instead of readable command names
* Fixed plugin browse showing misleading "Space to Toggle" hint for already-installed plugins
* Fixed hook blocking errors (exit code 2) not showing stderr to the user
* Fixed file resolution failing for @-mentions with anchor fragments (e.g., `@README.md#installation`)
* Fixed FileReadTool blocking the process on FIFOs, `/dev/stdin`, and large files
* Fixed background task notifications not being delivered in streaming Agent SDK mode
* Fixed cursor jumping to end on each keystroke in classifier rule input
* Fixed markdown link display text being dropped for raw URL
* Fixed auto-compact failure error notifications being shown to users
* Fixed permission wait time being included in subagent elapsed time display
* Fixed proactive ticks firing while in plan mode
* Fixed clear stale permission rules when settings change on disk
* Fixed hook blocking errors showing stderr content in UI

**2.1.39**

February 10, 2026

* Improved terminal rendering performance
* Fixed fatal errors being swallowed instead of displayed
* Fixed process hanging after session close
* Fixed character loss at terminal screen boundary
* Fixed blank lines in verbose transcript view

**2.1.38**

February 10, 2026

* Fixed VS Code terminal scroll-to-top regression introduced in 2.1.37
* Fixed Tab key queueing slash commands instead of autocompleting
* Fixed bash permission matching for commands using environment variable wrappers
* Fixed text between tool uses disappearing when not using streaming
* Fixed duplicate sessions when resuming in VS Code extension
* Improved heredoc delimiter parsing to prevent command smuggling
* Blocked writes to `.claude/skills` directory in sandbox mode

**2.1.37**

February 7, 2026

* Fixed an issue where /fast was not immediately available after enabling /extra-usage

**2.1.36**

February 7, 2026

* Fast mode is now available for Opus 4.6. Learn more at [https://code.claude.com/docs/en/fast-mode](https://code.claude.com/docs/en/fast-mode)

**2.1.34**

February 6, 2026

* Fixed a crash when agent teams setting changed between renders
* Fixed a bug where commands excluded from sandboxing (via `sandbox.excludedCommands` or `dangerouslyDisableSandbox`) could bypass the Bash ask permission rule when `autoAllowBashIfSandboxed` was enabled

**2.1.33**

February 6, 2026

**Added**

* Added `TeammateIdle` and `TaskCompleted` hook events for multi-agent workflows
* Added support for restricting which sub-agents can be spawned via `Task(agent_type)` syntax in agent "tools" frontmatter
* Added `memory` frontmatter field support for agents, enabling persistent memory with `user`, `project`, or `local` scope
* Added plugin name to skill descriptions and `/skills` menu for better discoverability
* VSCode: Added support for remote sessions, allowing OAuth users to browse and resume sessions from claude.ai
* VSCode: Added git branch and message count to the session picker, with support for searching by branch name

**Changed**

* Errors from invalid managed settings are now surfaced

**Improved**

* Improved error messages for API connection failures — now shows specific cause (e.g., ECONNREFUSED, SSL errors) instead of generic "Connection error"

**8 bug fixes**

* Fixed agent teammate sessions in tmux to send and receive messages
* Fixed warnings about agent teams not being available on your current plan
* Fixed an issue where submitting a new message while the model was in extended thinking would interrupt the thinking phase
* Fixed an API error that could occur when aborting mid-stream, where whitespace text combined with a thinking block would bypass normalization and produce an invalid request
* Fixed API proxy compatibility issue where 404 errors on streaming endpoints no longer triggered non-streaming fallback
* Fixed an issue where proxy settings configured via `settings.json` environment variables were not applied to WebFetch and other HTTP requests on the Node.js build
* Fixed `/resume` session picker showing raw XML markup instead of clean titles for sessions started with slash commands
* VSCode: Fixed scroll-to-bottom under-scrolling on initial session load and session switch

**2.1.32**

February 5, 2026

**Added**

* Added research preview agent teams feature for multi-agent collaboration (token-intensive feature, requires setting CLAUDE_CODE_EXPERIMENTAL_AGENT_TEAMS=1)
* Added "Summarize from here" to the message selector, allowing partial conversation summarization.
* VSCode: Added spinner when loading past conversations list

**Changed**

* Claude Opus 4.6 is now available!
* Claude now automatically records and recalls memories as it works
* Skills defined in `.claude/skills/` within additional directories (`--add-dir`) are now loaded automatically.
* Updated --resume to re-use --agent value specified in previous conversation by default.
* Skill character budget now scales with context window (2% of context), so users with larger context windows can see more skill descriptions without truncation

**Fixed**

* Fixed `@` file completion showing incorrect relative paths when running from a subdirectory
* Fixed: Bash tool no longer throws "Bad substitution" errors when heredocs contain JavaScript template literals like `${index + 1}`, which previously interrupted tool execution
* Fixed Thai/Lao spacing vowels (สระ า, ำ) not rendering correctly in the input field
* VSCode: Fixed slash commands incorrectly being executed when pressing Enter with preceding text in the input field

**2.1.31**

February 4, 2026

**Added**

* Added session resume hint on exit, showing how to continue your conversation later
* Added support for full-width (zenkaku) space input from Japanese IME in checkbox selection

**Changed**

* Reduced layout jitter in the terminal when the spinner appears and disappears during streaming
* Removed misleading Anthropic API pricing from model selector for third-party provider (Bedrock, Vertex, Foundry) users

**Improved**

* Improved system prompts to more clearly guide the model toward using dedicated tools (Read, Edit, Glob, Grep) instead of bash equivalents (`cat`, `sed`, `grep`, `find`), reducing unnecessary bash command usage
* Improved PDF and request size error messages to show actual limits (100 pages, 20MB)

**5 bug fixes**

* Fixed PDF too large errors permanently locking up sessions, requiring users to start a new conversation
* Fixed bash commands incorrectly reporting failure with "Read-only file system" errors when sandbox mode was enabled
* Fixed a crash that made sessions unusable after entering plan mode when project config in `~/.claude.json` was missing default fields
* Fixed `temperatureOverride` being silently ignored in the streaming API path, causing all streaming requests to use the default temperature (1) regardless of the configured override
* Fixed LSP shutdown/exit compatibility with strict language servers that reject null params

**2.1.30**

February 3, 2026

**Added**

* Added `pages` parameter to the Read tool for PDFs, allowing specific page ranges to be read (e.g., `pages: "1-5"`). Large PDFs (>10 pages) now return a lightweight reference when `@` mentioned instead of being inlined into context.
* Added pre-configured OAuth client credentials for MCP servers that don't support Dynamic Client Registration (e.g., Slack). Use `--client-id` and `--client-secret` with `claude mcp add`.
* Added `/debug` for Claude to help troubleshoot the current session
* Added support for additional `git log` and `git show` flags in read-only mode (e.g., `--topo-order`, `--cherry-pick`, `--format`, `--raw`)
* Added token count, tool uses, and duration metrics to Task tool results
* Added reduced motion mode to the config
* \[VSCode] Added multiline input support to the "Other" text input in question dialogs (use Shift+Enter for new lines)

**Changed**

* Changed `/model` to execute immediately instead of being queued

**Improved**

* Improved memory usage for `--resume` (68% reduction for users with many sessions) by replacing the session index with lightweight stat-based loading and progressive enrichment
* Improved `TaskStop` tool to display the stopped command/task description in the result line instead of a generic "Task stopped" message

**9 bug fixes**

* Fixed phantom "(no content)" text blocks appearing in API conversation history, reducing token waste and potential model confusion
* Fixed prompt cache not correctly invalidating when tool descriptions or input schemas changed, only when tool names changed
* Fixed 400 errors that could occur after running `/login` when the conversation contained thinking blocks
* Fixed a hang when resuming sessions with corrupted transcript files containing `parentUuid` cycles
* Fixed rate limit message showing incorrect "/upgrade" suggestion for Max 20x users when extra-usage is unavailable
* Fixed permission dialogs stealing focus while actively typing
* Fixed subagents not being able to access SDK-provided MCP tools because they were not synced to the shared application state
* Fixed a regression where Windows users with a `.bashrc` file could not run bash commands
* \[VSCode] Fixed duplicate sessions appearing in the session list when starting a new conversation

**2.1.29**

January 31, 2026

* Fixed startup performance issues when resuming sessions that have `saved_hook_context`

**2.1.27**

January 30, 2026

* Added tool call failures and denials to debug logs
* Fixed context management validation error for gateway users, ensuring `CLAUDE_CODE_DISABLE_EXPERIMENTAL_BETAS=1` avoids the error
* Added `--from-pr` flag to resume sessions linked to a specific GitHub PR number or URL
* Sessions are now automatically linked to PRs when created via `gh pr create`
* Fixed /context command not displaying colored output
* Fixed status bar duplicating background task indicator when PR status was shown
* Windows: Fixed bash command execution failing for users with `.bashrc` files
* Windows: Fixed console windows flashing when spawning child processes
* VSCode: Fixed OAuth token expiration causing 401 errors after extended sessions

**2.1.25**

January 29, 2026

* Fixed beta header validation error for gateway users on Bedrock and Vertex, ensuring `CLAUDE_CODE_DISABLE_EXPERIMENTAL_BETAS=1` avoids the error

**2.1.23**

January 29, 2026

**Added**

* Added customizable spinner verbs setting (`spinnerVerbs`)

**Changed**

* Changed Bash commands to show timeout duration alongside elapsed time
* Changed merged pull requests to show a purple status indicator in the prompt footer

**Improved**

* Improved terminal rendering performance with optimized screen data layout

**7 bug fixes**

* Fixed mTLS and proxy connectivity for users behind corporate proxies or using client certificates
* Fixed per-user temp directory isolation to prevent permission conflicts on shared systems
* Fixed a race condition that could cause 400 errors when prompt caching scope was enabled
* Fixed pending async hooks not being cancelled when headless streaming sessions ended
* Fixed tab completion not updating the input field when accepting a suggestion
* Fixed ripgrep search timeouts silently returning empty results instead of reporting errors
* \[IDE] Fixed model options displaying incorrect region strings for Bedrock users in headless mode

**2.1.22**

January 28, 2026

* Fixed structured outputs for non-interactive (-p) mode

**2.1.21**

January 28, 2026

**Added**

* Added support for full-width (zenkaku) number input from Japanese IME in option selection prompts
* \[VSCode] Added automatic Python virtual environment activation, ensuring `python` and `pip` commands use the correct interpreter (configurable via `claudeCode.usePythonEnvironment` setting)

**Improved**

* Improved read/search progress indicators to show "Reading…" while in progress and "Read" when complete
* Improved Claude to prefer file operation tools (Read, Edit, Write) over bash equivalents (cat, sed, awk)

**6 bug fixes**

* Fixed shell completion cache files being truncated on exit
* Fixed API errors when resuming sessions that were interrupted during tool execution
* Fixed auto-compact triggering too early on models with large output token limits
* Fixed task IDs potentially being reused after deletion
* Fixed file search not working in VS Code extension on Windows
* \[VSCode] Fixed message action buttons having incorrect background colors

**2.1.20**

January 27, 2026

**Added**

* Added arrow key history navigation in vim normal mode when cursor cannot move further
* Added external editor shortcut (Ctrl+G) to the help menu for better discoverability
* Added PR review status indicator to the prompt footer, showing the current branch's PR state (approved, changes requested, pending, or draft) as a colored dot with a clickable link
* Added support for loading `CLAUDE.md` files from additional directories specified via `--add-dir` flag (requires setting `CLAUDE_CODE_ADDITIONAL_DIRECTORIES_CLAUDE_MD=1`)
* Added ability to delete tasks via the `TaskUpdate` tool

**Changed**

* Changed collapsed read/search groups to show present tense ("Reading", "Searching for") while in progress, and past tense ("Read", "Searched for") when complete
* Changed `ToolSearch` results to appear as a brief notification instead of inline in the conversation
* Changed the `/commit-push-pr` skill to automatically post PR URLs to Slack channels when configured via MCP tools
* Changed the `/copy` command to be available to all users
* Changed background agents to prompt for tool permissions before launching
* Changed permission rules like `Bash(*)` to be accepted and treated as equivalent to `Bash`
* Changed config backups to be timestamped and rotated (keeping 5 most recent) to prevent data loss

**Improved**

* Improved `/sandbox` command UI to show dependency status with installation instructions when dependencies are missing
* Improved thinking status text with a subtle shimmer animation
* Improved task list to dynamically adjust visible items based on terminal height
* Improved fork conversation hint to show how to resume the original session

**12 bug fixes**

* Fixed session compaction issues that could cause resume to load full history instead of the compact summary
* Fixed agents sometimes ignoring user messages sent while actively working on a task
* Fixed wide character (emoji, CJK) rendering artifacts where trailing columns were not cleared when replaced by narrower characters
* Fixed JSON parsing errors when MCP tool responses contain special Unicode characters
* Fixed up/down arrow keys in multi-line and wrapped text input to prioritize cursor movement over history navigation
* Fixed draft prompt being lost when pressing UP arrow to navigate command history
* Fixed ghost text flickering when typing slash commands mid-input
* Fixed marketplace source removal not properly deleting settings
* Fixed duplicate output in some commands like `/context`
* Fixed task list sometimes showing outside the main conversation view
* Fixed syntax highlighting for diffs occurring within multiline constructs like Python docstrings
* Fixed crashes when cancelling tool use

**2.1.19**

January 23, 2026

**Added**

* Added env var `CLAUDE_CODE_ENABLE_TASKS`, set to `false` to keep the old system temporarily
* Added shorthand `$0`, `$1`, etc. for accessing individual arguments in custom commands
* \[SDK] Added replay of `queued_command` attachment messages as `SDKUserMessageReplay` events when `replayUserMessages` is enabled

**Changed**

* Changed skills without additional permissions or hooks to be allowed without requiring approval
* Changed indexed argument syntax from `$ARGUMENTS.0` to `$ARGUMENTS[0]` (bracket syntax)
* \[VSCode] Enabled session forking and rewind functionality for all users

**8 bug fixes**

* Fixed crashes on processors without AVX instruction support
* Fixed dangling Claude Code processes when terminal is closed by catching EIO errors from `process.exit()` and using SIGKILL as fallback
* Fixed `/rename` and `/tag` not updating the correct session when resuming from a different directory (e.g., git worktrees)
* Fixed resuming sessions by custom title not working when run from a different directory
* Fixed pasted text content being lost when using prompt stash (Ctrl+S) and restore
* Fixed agent list displaying "Sonnet (default)" instead of "Inherit (default)" for agents without an explicit model setting
* Fixed backgrounded hook commands not returning early, potentially causing the session to wait on a process that was intentionally backgrounded
* Fixed file write preview omitting empty lines

**2.1.18**

January 23, 2026

* Added customizable keyboard shortcuts. Configure keybindings per context, create chord sequences, and personalize your workflow. Run `/keybindings` to get started. Learn more at [https://code.claude.com/docs/en/keybindings](https://code.claude.com/docs/en/keybindings)

**2.1.17**

January 22, 2026

* Fixed crashes on processors without AVX instruction support

**2.1.16**

January 22, 2026

* Added new task management system, including new capabilities like dependency tracking
* \[VSCode] Added native plugin management support
* \[VSCode] Added ability for OAuth users to browse and resume remote Claude sessions from the Sessions dialog
* Fixed out-of-memory crashes when resuming sessions with heavy subagent usage
* Fixed an issue where the "context remaining" warning was not hidden after running `/compact`
* Fixed session titles on the resume screen not respecting the user's language setting
* \[IDE] Fixed a race condition on Windows where the Claude Code sidebar view container would not appear on start

**2.1.15**

January 21, 2026

* Added deprecation notification for npm installations - run `claude install` or see [https://code.claude.com/docs/en/setup](https://code.claude.com/docs/en/setup) for more options
* Improved UI rendering performance with React Compiler
* Fixed the "Context left until auto-compact" warning not disappearing after running `/compact`
* Fixed MCP stdio server timeout not killing child process, which could cause UI freezes

**2.1.14**

January 20, 2026

**Added**

* Added history-based autocomplete in bash mode (`!`) - type a partial command and press Tab to complete from your bash command history
* Added search to installed plugins list - type to filter by name or description
* Added support for pinning plugins to specific git commit SHAs, allowing marketplace entries to install exact versions
* \[VSCode] Added `/usage` command to display current plan usage

**Improved**

* Improved backspace to delete pasted text as a single token instead of one character at a time

**11 bug fixes**

* Fixed a regression where the context window blocking limit was calculated too aggressively, blocking users at \~65% context usage instead of the intended \~98%
* Fixed memory issues that could cause crashes when running parallel subagents
* Fixed memory leak in long-running sessions where stream resources were not cleaned up after shell commands completed
* Fixed `@` symbol incorrectly triggering file autocomplete suggestions in bash mode
* Fixed `@`-mention menu folder click behavior to navigate into directories instead of selecting them
* Fixed `/feedback` command generating invalid GitHub issue URLs when description is very long
* Fixed `/context` command to show the same token count and percentage as the status line in verbose mode
* Fixed an issue where `/config`, `/context`, `/model`, and `/todos` command overlays could close unexpectedly
* Fixed slash command autocomplete selecting wrong command when typing similar commands (e.g., `/context` vs `/compact`)
* Fixed inconsistent back navigation in plugin marketplace when only one marketplace is configured
* Fixed iTerm2 progress bar not clearing properly on exit, preventing lingering indicators and bell sounds

**2.1.12**

January 17, 2026

* Fixed message rendering bug

**2.1.11**

January 17, 2026

* Fixed excessive MCP connection requests for HTTP/SSE transports

**2.1.10**

January 17, 2026

* Added new `Setup` hook event that can be triggered via `--init`, `--init-only`, or `--maintenance` CLI flags for repository setup and maintenance operations
* Added keyboard shortcut 'c' to copy OAuth URL when browser doesn't open automatically during login
* Fixed a crash when running bash commands containing heredocs with JavaScript template literals like `${index + 1}`
* Improved startup to capture keystrokes typed before the REPL is fully ready
* Improved file suggestions to show as removable attachments instead of inserting text when accepted
* \[VSCode] Added install count display to plugin listings
* \[VSCode] Added trust warning when installing plugins

**2.1.9**

January 16, 2026

* Added `auto:N` syntax for configuring the MCP tool search auto-enable threshold, where N is the context window percentage (0-100)
* Added `plansDirectory` setting to customize where plan files are stored
* Added external editor support (Ctrl+G) in AskUserQuestion "Other" input field
* Added session URL attribution to commits and PRs created from web sessions
* Added support for `PreToolUse` hooks to return `additionalContext` to the model
* Added `${CLAUDE_SESSION_ID}` string substitution for skills to access the current session ID
* Fixed long sessions with parallel tool calls failing with an API error about orphan tool_result blocks
* Fixed MCP server reconnection hanging when cached connection promise never resolves
* Fixed Ctrl+Z suspend not working in terminals using Kitty keyboard protocol (Ghostty, iTerm2, kitty, WezTerm)

**2.1.7**

January 14, 2026

**Added**

* Added `showTurnDuration` setting to hide turn duration messages (e.g., "Cooked for 1m 6s")
* Added ability to provide feedback when accepting permission prompts
* Added inline display of agent's final response in task notifications, making it easier to see results without reading the full transcript file

**Changed**

* Enabled MCP tool search auto mode by default for all users. When MCP tool descriptions exceed 10% of the context window, they are automatically deferred and discovered via the MCPSearch tool instead of being loaded upfront. This reduces context usage for users with many MCP tools configured. Users can disable this by adding `MCPSearch` to `disallowedTools` in their settings.
* Changed OAuth and API Console URLs from console.anthropic.com to platform.claude.com

**Improved**

* Improved typing responsiveness by reducing memory allocation overhead in terminal rendering

**9 bug fixes**

* Fixed security vulnerability where wildcard permission rules could match compound commands containing shell operators
* Fixed false "file modified" errors on Windows when cloud sync tools, antivirus scanners, or Git touch file timestamps without changing content
* Fixed orphaned tool_result errors when sibling tools fail during streaming execution
* Fixed context window blocking limit being calculated using the full context window instead of the effective context window (which reserves space for max output tokens)
* Fixed spinner briefly flashing when running local slash commands like `/model` or `/theme`
* Fixed terminal title animation jitter by using fixed-width braille characters
* Fixed plugins with git submodules not being fully initialized when installed
* Fixed bash commands failing on Windows when temp directory paths contained characters like `t` or `n` that were misinterpreted as escape sequences
* \[VSCode] Fixed `claudeProcessWrapper` setting passing the wrapper path instead of the Claude binary path

**2.1.6**

January 13, 2026

**Added**

* Added search functionality to `/config` command for quickly filtering settings
* Added Updates section to `/doctor` showing auto-update channel and available npm versions (stable/latest)
* Added date range filtering to `/stats` command - press `r` to cycle between Last 7 days, Last 30 days, and All time
* Added automatic discovery of skills from nested `.claude/skills` directories when working with files in subdirectories
* Added `context_window.used_percentage` and `context_window.remaining_percentage` fields to status line input for easier context window display
* Added an error display when the editor fails during Ctrl+G

**Changed**

* Updated "Help improve Claude" setting fetch to refresh OAuth and retry when it fails due to a stale OAuth token
* Changed task notification display to cap at 3 lines with overflow summary when multiple background tasks complete simultaneously
* Changed terminal title to "Claude Code" on startup for better window identification
* Removed ability to @-mention MCP servers to enable/disable - use `/mcp enable <name>` instead

**Improved**

* Improved the external CLAUDE.md imports approval dialog to show which files are being imported and from where
* Improved the `/tasks` dialog to go directly to task details when there's only one background task running
* Improved @ autocomplete with icons for different suggestion types and single-line formatting

**12 bug fixes**

* Fixed permission bypass via shell line continuation that could allow blocked commands to execute
* Fixed false "File has been unexpectedly modified" errors when file watchers touch files without changing content
* Fixed text styling (bold, colors) getting progressively misaligned in multi-line responses
* Fixed the feedback panel closing unexpectedly when typing 'n' in the description field
* Fixed rate limit warning appearing at low usage after weekly reset (now requires 70% usage)
* Fixed rate limit options menu incorrectly auto-opening when resuming a previous session
* Fixed numpad keys outputting escape sequences instead of characters in Kitty keyboard protocol terminals
* Fixed Option+Return not inserting newlines in Kitty keyboard protocol terminals
* Fixed corrupted config backup files accumulating in the home directory (now only one backup is created per config file)
* Fixed `mcp list` and `mcp get` commands leaving orphaned MCP server processes
* Fixed visual artifacts in ink2 mode when nodes become hidden via `display:none`
* \[VSCode] Fixed usage indicator not updating after manual compact

**2.1.5**

January 12, 2026

* Added `CLAUDE_CODE_TMPDIR` environment variable to override the temp directory used for internal temp files, useful for environments with custom temp directory requirements

**2.1.4**

January 11, 2026

* Added `CLAUDE_CODE_DISABLE_BACKGROUND_TASKS` environment variable to disable all background task functionality including auto-backgrounding and the Ctrl+B shortcut
* Fixed "Help improve Claude" setting fetch to refresh OAuth and retry when it fails due to a stale OAuth token

**2.1.3**

January 9, 2026

**Added**

* Added release channel (`stable` or `latest`) toggle to `/config`
* Added detection and warnings for unreachable permission rules, with warnings in `/doctor` and after saving rules that include the source of each rule and actionable fix guidance
* \[VSCode] Added clickable destination selector for permission requests, allowing you to choose where settings are saved (this project, all projects, shared with team, or session only)

**Changed**

* Merged slash commands and skills, simplifying the mental model with no change in behavior
* Changed tool hook execution timeout from 60 seconds to 10 minutes

**Improved**

* Improved terminal rendering stability by preventing uncontrolled writes from corrupting cursor state
* Improved slash command suggestion readability by truncating long descriptions to 2 lines

**6 bug fixes**

* Fixed plan files persisting across `/clear` commands, now ensuring a fresh plan file is used after clearing a conversation
* Fixed false skill duplicate detection on filesystems with large inodes (e.g., ExFAT) by using 64-bit precision for inode values
* Fixed mismatch between background task count in status bar and items shown in tasks dialog
* Fixed sub-agents using the wrong model during conversation compaction
* Fixed web search in sub-agents using incorrect model
* Fixed trust dialog acceptance when running from the home directory not enabling trust-requiring features like hooks during the session

**2.1.2**

January 9, 2026

**Added**

* Added source path metadata to images dragged onto the terminal, helping Claude understand where images originated
* Added clickable hyperlinks for file paths in tool output in terminals that support OSC 8 (like iTerm)
* Added support for Windows Package Manager (winget) installations with automatic detection and update instructions
* Added Shift+Tab keyboard shortcut in plan mode to quickly select "auto-accept edits" option
* Added `FORCE_AUTOUPDATE_PLUGINS` environment variable to allow plugin autoupdate even when the main auto-updater is disabled
* Added `agent_type` to SessionStart hook input, populated if `--agent` is specified

**Changed**

* Changed large bash command outputs to be saved to disk instead of truncated, allowing Claude to read the full content
* Changed large tool outputs to be persisted to disk instead of truncated, providing full output access via file references
* Changed `/plugins` installed tab to unify plugins and MCPs with scope-based grouping
* Deprecated Windows managed settings path `C:\ProgramData\ClaudeCode\managed-settings.json` - administrators should migrate to `C:\Program Files\ClaudeCode\managed-settings.json`
* \[SDK] Changed minimum zod peer dependency to ^4.0.0

**Improved**

* Improved Option-as-Meta hint on macOS to show terminal-specific instructions for native CSIu terminals like iTerm2, Kitty, and WezTerm
* Improved error message when pasting images over SSH to suggest using `scp` instead of the unhelpful clipboard shortcut hint
* Improved permission explainer to not flag routine dev workflows (git fetch/rebase, npm install, tests, PRs) as medium risk

**8 bug fixes**

* Fixed a command injection vulnerability in bash command processing where malformed input could execute arbitrary commands
* Fixed a memory leak where tree-sitter parse trees were not being freed, causing WASM memory to grow unbounded over long sessions
* Fixed binary files (images, PDFs, etc.) being accidentally included in memory when using `@include` directives in CLAUDE.md files
* Fixed updates incorrectly claiming another installation is in progress
* Fixed crash when socket files exist in watched directories (defense-in-depth for EOPNOTSUPP errors)
* Fixed remote session URL and teleport being broken when using `/tasks` command
* Fixed MCP tool names being exposed in analytics events by sanitizing user-specific server configurations
* \[VSCode] Fixed usage display not updating after manual compact

**2.1.0**

January 7, 2026

**Added**

* Added automatic skill hot-reload - skills created or modified in `~/.claude/skills` or `.claude/skills` are now immediately available without restarting the session
* Added support for running skills and slash commands in a forked sub-agent context using `context: fork` in skill frontmatter
* Added support for `agent` field in skills to specify agent type for execution
* Added `language` setting to configure Claude's response language (e.g., language: "japanese")
* Added `respectGitignore` support in `settings.json` for per-project control over @-mention file picker behavior
* Added `IS_DEMO` environment variable to hide email and organization from the UI, useful for streaming or recording sessions
* Added wildcard pattern matching for Bash tool permissions using `*` at any position in rules (e.g., `Bash(npm *)`, `Bash(* install)`, `Bash(git * main)`)
* Added unified Ctrl+B backgrounding for both bash commands and agents - pressing Ctrl+B now backgrounds all running foreground tasks simultaneously
* Added support for MCP `list_changed` notifications, allowing MCP servers to dynamically update their available tools, prompts, and resources without requiring reconnection
* Added `/teleport` and `/remote-env` slash commands for claude.ai subscribers, allowing them to resume and configure remote sessions
* Added support for disabling specific agents using `Task(AgentName)` syntax in settings.json permissions or the `--disallowedTools` CLI flag
* Added hooks support to agent frontmatter, allowing agents to define PreToolUse, PostToolUse, and Stop hooks scoped to the agent's lifecycle
* Added hooks support for skill and slash command frontmatter
* Added new Vim motions: `;` and `,` to repeat f/F/t/T motions, `y` operator for yank with `yy`/`Y`, `p`/`P` for paste, text objects (`iw`, `aw`, `iW`, `aW`, `i"`, `a"`, `i'`, `a'`, `i(`, `a(`, `i[`, `a[`, `i{`, `a{`), `>>` and `<<` for indent/dedent, and `J` to join lines
* Added `/plan` command shortcut to enable plan mode directly from the prompt
* Added slash command autocomplete support when `/` appears anywhere in input, not just at the beginning
* Added `--tools` flag support in interactive mode to restrict which built-in tools Claude can use during interactive sessions
* Added `CLAUDE_CODE_FILE_READ_MAX_OUTPUT_TOKENS` environment variable to override the default file read token limit
* Added support for `once: true` config for hooks
* Added support for YAML-style lists in frontmatter `allowed-tools` field for cleaner skill declarations
* Added support for prompt and agent hook types from plugins (previously only command hooks were supported)
* Added Cmd+V support for image paste in iTerm2 (maps to Ctrl+V)
* Added left/right arrow key navigation for cycling through tabs in dialogs
* Added real-time thinking block display in Ctrl+O transcript mode
* Added filepath to full output in background bash task details dialog
* Added Skills as a separate category in the context visualization
* \[VSCode] Added currently selected model name to the context menu
* \[VSCode] Added descriptive labels on auto-accept permission button (e.g., "Yes, allow npm for this project" instead of "Yes, and don't ask again")

**Changed**

* Changed Shift+Enter to work out of the box in iTerm2, WezTerm, Ghostty, and Kitty without modifying terminal configs
* Reduced permission prompts for complex bash commands
* Multiple optimizations to improve startup performance
* Updated Atlassian MCP integration to use a more reliable default configuration (streamable HTTP)
* Changed "Interrupted" message color from red to grey for a less alarming appearance
* Removed permission prompt when entering plan mode - users can now enter plan mode without approval
* Removed underline styling from image reference links
* \[SDK] Changed minimum zod peer dependency to ^4.0.0

**19 improvements**

* Improved CLI help output to display options and subcommands in alphabetical order for easier navigation
* Improved terminal rendering performance when using native installer or Bun, especially for text with emoji, ANSI codes, and Unicode characters
* Improved performance when reading Jupyter notebooks with many cells
* Improved reliability for piped input like `cat refactor.md | claude`
* Improved reliability for AskQuestion tool
* Improved sed in-place edit commands to render as file edits with diff preview
* Improved Claude to automatically continue when response is cut off due to output token limit, instead of showing an error message
* Improved compaction reliability
* Improved subagents (Task tool) to continue working after permission denial, allowing them to try alternative approaches
* Improved skills to show progress while executing, displaying tool uses as they happen
* Improved skills from `/skills/` directories to be visible in the slash command menu by default (opt-out with `user-invocable: false` in frontmatter)
* Improved skill suggestions to prioritize recently and frequently used skills
* Improved spinner feedback when waiting for the first response token
* Improved token count display in spinner to include tokens from background agents
* Improved incremental output for async agents to give the main thread more control and visibility
* Improved permission prompt UX with Tab hint moved to footer, cleaner Yes/No input labels with contextual placeholders
* Improved the Claude in Chrome notification with shortened help text and persistent display until dismissed
* Improved macOS screenshot paste reliability with TIFF format support
* Improved `/stats` output

**54 bug fixes**

* Fixed security issue where sensitive data (OAuth tokens, API keys, passwords) could be exposed in debug logs
* Fixed files and skills not being properly discovered when resuming sessions with `-c` or `--resume`
* Fixed pasted content being lost when replaying prompts from history using up arrow or Ctrl+R search
* Fixed Esc key with queued prompts to only move them to input without canceling the running task
* Fixed command search to prioritize exact and prefix matches on command names over fuzzy matches in descriptions
* Fixed PreToolUse hooks to allow `updatedInput` when returning `ask` permission decision, enabling hooks to act as middleware while still requesting user consent
* Fixed plugin path resolution for file-based marketplace sources
* Fixed LSP tool being incorrectly enabled when no LSP servers were configured
* Fixed background tasks failing with "git repository not found" error for repositories with dots in their names
* Fixed Claude in Chrome support for WSL environments
* Fixed Windows native installer silently failing when executable creation fails
* Fixed OAuth token refresh not triggering when server reports token expired but local expiration check disagrees
* Fixed session persistence getting stuck after transient server errors by recovering from 409 conflicts when the entry was actually stored
* Fixed session resume failures caused by orphaned tool results during concurrent tool execution
* Fixed a race condition where stale OAuth tokens could be read from the keychain cache during concurrent token refresh attempts
* Fixed AWS Bedrock subagents not inheriting EU/APAC cross-region inference model configuration, causing 403 errors when IAM permissions are scoped to specific regions
* Fixed API context overflow when background tasks produce large output by truncating to 30K chars with file path reference
* Fixed a hang when reading FIFO files by skipping symlink resolution for special file types
* Fixed terminal keyboard mode not being reset on exit in Ghostty, iTerm2, Kitty, and WezTerm
* Fixed Alt+B and Alt+F (word navigation) not working in iTerm2, Ghostty, Kitty, and WezTerm
* Fixed `${CLAUDE_PLUGIN_ROOT}` not being substituted in plugin `allowed-tools` frontmatter, which caused tools to incorrectly require approval
* Fixed files created by the Write tool using hardcoded 0o600 permissions instead of respecting the system umask
* Fixed commands with `$()` command substitution failing with parse errors
* Fixed multi-line bash commands with backslash continuations being incorrectly split and flagged for permissions
* Fixed bash command prefix extraction to correctly identify subcommands after global options (e.g., `git -C /path log` now correctly matches `Bash(git log:*)` rules)
* Fixed slash commands passed as CLI arguments (e.g., `claude /context`) not being executed properly
* Fixed pressing Enter after Tab-completing a slash command selecting a different command instead of submitting the completed one
* Fixed slash command argument hint flickering and inconsistent display when typing commands with arguments
* Fixed Claude sometimes redundantly invoking the Skill tool when running slash commands directly
* Fixed skill token estimates in `/context` to accurately reflect frontmatter-only loading
* Fixed subagents sometimes not inheriting the parent's model by default
* Fixed model picker showing incorrect selection for Bedrock/Vertex users using `--model haiku`
* Fixed duplicate Bash commands appearing in permission request option labels
* Fixed noisy output when background tasks complete - now shows clean completion message instead of raw output
* Fixed background task completion notifications to appear proactively with bullet point
* Fixed forked slash commands showing "AbortError" instead of "Interrupted" message when cancelled
* Fixed cursor disappearing after dismissing permission dialogs
* Fixed `/hooks` menu selecting wrong hook type when scrolling to a different option
* Fixed images in queued prompts showing as "\[object Object]" when pressing Esc to cancel
* Fixed images being silently dropped when queueing messages while backgrounding a task
* Fixed large pasted images failing with "Image was too large" error
* Fixed extra blank lines in multiline prompts containing CJK characters (Japanese, Chinese, Korean)
* Fixed ultrathink keyword highlighting being applied to wrong characters when user prompt text wraps to multiple lines
* Fixed collapsed "Reading X files…" indicator incorrectly switching to past tense when thinking blocks appear mid-stream
* Fixed Bash read commands (like `ls` and `cat`) not being counted in collapsed read/search groups, causing groups to incorrectly show "Read 0 files"
* Fixed spinner token counter to properly accumulate tokens from subagents during execution
* Fixed memory leak in git diff parsing where sliced strings retained large parent strings
* Fixed race condition where LSP tool could return "no server available" during startup
* Fixed feedback submission hanging indefinitely when network requests timeout
* Fixed search mode in plugin discovery and log selector views exiting when pressing up arrow
* Fixed hook success message showing trailing colon when hook has no output
* \[VSCode] Fixed paragraph breaks not rendering in markdown content
* \[VSCode] Fixed scrolling in the extension inadvertently scrolling the parent iframe
* \[Windows] Fixed issue with improper rendering

**2.0.76**

January 7, 2026

* Fixed issue with macOS code-sign warning when using Claude in Chrome integration

**2.0.75**

January 7, 2026

* Minor bugfixes

**2.0.74**

December 19, 2025

**Added**

* Added LSP (Language Server Protocol) tool for code intelligence features like go-to-definition, find references, and hover documentation
* Added `/terminal-setup` support for Kitty, Alacritty, Zed, and Warp terminals
* Added ctrl+t shortcut in `/theme` to toggle syntax highlighting on/off
* Added syntax highlighting info to theme picker
* Added guidance for macOS users when Alt shortcuts fail due to terminal configuration
* \[VSCode] Added gift tag pictogram for year-end promotion message

**Improved**

* Improved `/context` command visualization with grouped skills and agents by source, slash commands, and sorted token count

**6 bug fixes**

* Fixed skill `allowed-tools` not being applied to tools invoked by the skill
* Fixed Opus 4.5 tip incorrectly showing when user was already using Opus
* Fixed a potential crash when syntax highlighting isn't initialized correctly
* Fixed visual bug in `/plugins discover` where list selection indicator showed while search box was focused
* Fixed macOS keyboard shortcuts to display 'opt' instead of 'alt'
* \[Windows] Fixed issue with improper rendering

**2.0.73**

December 19, 2025

* Added clickable `[Image #N]` links that open attached images in the default viewer
* Added alt-y yank-pop to cycle through kill ring history after ctrl-y yank
* Added search filtering to the plugin discover screen (type to filter by name, description, or marketplace)
* Added support for custom session IDs when forking sessions with `--session-id` combined with `--resume` or `--continue` and `--fork-session`
* Fixed slow input history cycling and race condition that could overwrite text after message submission
* Improved `/theme` command to open theme picker directly
* Improved theme picker UI
* Improved search UX across resume session, permissions, and plugins screens with a unified SearchBox component
* \[VSCode] Added tab icon badges showing pending permissions (blue) and unread completions (orange)

**2.0.72**

December 17, 2025

**Added**

* Added Claude in Chrome (Beta) feature that works with the Chrome extension ([https://claude.ai/chrome](https://claude.ai/chrome)) to let you control your browser directly from Claude Code
* Added scannable QR code to mobile app tip for quick app downloads
* Added loading indicator when resuming conversations for better feedback

**Changed**

* Reduced terminal flickering
* Changed thinking toggle from Tab to Alt+T to avoid accidental triggers

**Improved**

* Improved @ mention file suggestion speed (\~3× faster in git repositories)
* Improved file suggestion performance in repos with `.ignore` or `.rgignore` files
* Improved settings validation errors to be more prominent

**Fixed**

* Fixed `/context` command not respecting custom system prompts in non-interactive mode
* Fixed order of consecutive Ctrl+K lines when pasting with Ctrl+Y

**2.0.71**

December 16, 2025

* Added /config toggle to enable/disable prompt suggestions
* Added `/settings` as an alias for the `/config` command
* Fixed @ file reference suggestions incorrectly triggering when cursor is in the middle of a path
* Fixed MCP servers from `.mcp.json` not loading when using `--dangerously-skip-permissions`
* Fixed permission rules incorrectly rejecting valid bash commands containing shell glob patterns (e.g., `ls *.txt`, `for f in *.png`)
* Bedrock: Environment variable `ANTHROPIC_BEDROCK_BASE_URL` is now respected for token counting and inference profile listing
* New syntax highlighting engine for native build

**2.0.70**

December 15, 2025

**Added**

* Added Enter key to accept and submit prompt suggestions immediately (tab still accepts for editing)
* Added wildcard syntax `mcp__server__*` for MCP tool permissions to allow or deny all tools from a server
* Added auto-update toggle for plugin marketplaces, allowing per-marketplace control over automatic updates
* Added `current_usage` field to status line input, enabling accurate context window percentage calculations

**Changed**

* Removed # shortcut for quick memory entry (tell Claude to edit your CLAUDE.md instead)

**Improved**

* Improved memory usage by 3x for large conversations
* Improved resolution of stats screenshots copied to clipboard (Ctrl+S) for crisper images
* Improve UI for file creation permission dialog

**Fixed**

* Fixed input being cleared when processing queued commands while the user was typing
* Fixed prompt suggestions replacing typed input when pressing Tab
* Fixed diff view not updating when terminal is resized
* Fix thinking mode toggle in /config not persisting correctly

**2.0.69**

December 13, 2025

* Minor bugfixes

**2.0.68**

December 12, 2025

* Fixed IME (Input Method Editor) support for languages like Chinese, Japanese, and Korean by correctly positioning the composition window at the cursor
* Fixed a bug where disallowed MCP tools were visible to the model
* Fixed an issue where steering messages could be lost while a subagent is working
* Fixed Option+Arrow word navigation treating entire CJK (Chinese, Japanese, Korean) text sequences as a single word instead of navigating by word boundaries
* Improved plan mode exit UX: show simplified yes/no dialog when exiting with empty or missing plan instead of throwing an error
* Add support for enterprise managed settings. Contact your Anthropic account team to enable this feature.

**2.0.67**

December 12, 2025

**Added**

* Added search functionality to `/permissions` command with `/` keyboard shortcut for filtering rules by tool name

**Changed**

* Thinking mode is now enabled by default for Opus 4.5
* Thinking mode configuration has moved to /config
* Show reason why autoupdater is disabled in `/doctor`

**7 bug fixes**

* Fixed false "Another process is currently updating Claude" error when running `claude update` while another instance is already on the latest version
* Fixed MCP servers from `.mcp.json` being stuck in pending state when running in non-interactive mode (`-p` flag or piped input)
* Fixed scroll position resetting after deleting a permission rule in `/permissions`
* Fixed word deletion (opt+delete) and word navigation (opt+arrow) not working correctly with non-Latin text such as Cyrillic, Greek, Arabic, Hebrew, Thai, and Chinese
* Fixed `claude install --force` not bypassing stale lock files
* Fixed consecutive @\~/ file references in CLAUDE.md being incorrectly parsed due to markdown strikethrough interference
* Windows: Fixed plugin MCP servers failing due to colons in log directory paths

**2.0.65**

December 11, 2025

* Added ability to switch models while writing a prompt using alt+p (linux, windows), option+p (macos).
* Added context window information to status line input
* Added `fileSuggestion` setting for custom `@` file search commands
* Added `CLAUDE_CODE_SHELL` environment variable to override automatic shell detection (useful when login shell differs from actual working shell)
* Fixed prompt not being saved to history when aborting a query with Escape
* Fixed Read tool image handling to identify format from bytes instead of file extension

**2.0.64**

December 10, 2025

**Added**

* Added named session support: use `/rename` to name sessions, `/resume <name>` in REPL or `claude --resume <name>` from the terminal to resume them
* Added support for .claude/rules/\`.  See [https://code.claude.com/docs/en/memory](https://code.claude.com/docs/en/memory) for details.
* Added image dimension metadata when images are resized, enabling accurate coordinate mappings for large images
* VSCode: Added copy-to-clipboard button on code blocks and bash tool inputs
* Bedrock: Add support for `aws login` AWS Management Console credentials

**Changed**

* Made auto-compacting instant
* Agents and bash commands can run asynchronously and send messages to wake up the main agent
* /stats now provides users with interesting CC stats, such as favorite model, usage graph, usage streak
* Unshipped AgentOutputTool and BashOutputTool, in favor of a new unified TaskOutputTool

**Improved**

* Improved `/resume` screen with grouped forked sessions and keyboard shortcuts for preview (P) and rename (R)
* Bedrock: Improve efficiency of token counting

**Fixed**

* Fixed auto-loading .env when using native installer
* Fixed `--system-prompt` being ignored when using `--continue` or `--resume` flags
* VSCode: Fixed extension not working on Windows ARM64 by falling back to x64 binary via emulation

**2.0.62**

December 9, 2025

* Added "(Recommended)" indicator for multiple-choice questions, with the recommended option moved to the top of the list
* Added `attribution` setting to customize commit and PR bylines (deprecates `includeCoAuthoredBy`)
* Fixed duplicate slash commands appearing when \~/.claude is symlinked to a project directory
* Fixed slash command selection not working when multiple commands share the same name
* Fixed an issue where skill files inside symlinked skill directories could become circular symlinks
* Fixed running versions getting removed because lock file incorrectly going stale
* Fixed IDE diff tab not closing when rejecting file changes

**2.0.61**

December 7, 2025

* Reverted VSCode support for multiple terminal clients due to responsiveness issues.

**2.0.60**

December 6, 2025

* Added background agent support. Agents run in the background while you work
* Added --disable-slash-commands CLI flag to disable all slash commands
* Added model name to "Co-Authored-By" commit messages
* Enabled "/mcp enable \[server-name]" or "/mcp disable \[server-name]" to quickly toggle all servers
* Updated Fetch to skip summarization for pre-approved websites
* VSCode: Added support for multiple terminal clients connecting to the IDE server simultaneously

**2.0.59**

December 4, 2025

* Added --agent CLI flag to override the agent setting for the current session
* Added `agent` setting to configure main thread with a specific agent's system prompt, tool restrictions, and model
* VS Code: Fixed .claude.json config file being read from incorrect location

**2.0.58**

December 3, 2025

* Pro users now have access to Opus 4.5 as part of their subscription!
* Fixed timer duration showing "11m 60s" instead of "12m 0s"
* Windows: Managed settings now prefer `C:\Program Files\ClaudeCode` if it exists. Support for `C:\ProgramData\ClaudeCode` will be removed in a future version.

**2.0.57**

December 3, 2025

* Added feedback input when rejecting plans, allowing users to tell Claude what to change
* VSCode: Added streaming message support for real-time response display

**2.0.56**

December 2, 2025

* Added setting to enable/disable terminal progress bar (OSC 9;4)
* VSCode Extension: Added support for VS Code's secondary sidebar (VS Code 1.97+), allowing Claude Code to be displayed in the right sidebar while keeping the file explorer on the left. Requires setting sidebar as Preferred Location in the config.

**2.0.55**

November 26, 2025

* Fixed proxy DNS resolution being forced on by default. Now opt-in via `CLAUDE_CODE_PROXY_RESOLVES_HOSTS=true` environment variable
* Fixed keyboard navigation becoming unresponsive when holding down arrow keys in memory location selector
* Improved AskUserQuestion tool to auto-submit single-select questions on the last question, eliminating the extra review screen for simple question flows
* Improved fuzzy matching for `@` file suggestions with faster, more accurate results

**2.0.54**

November 26, 2025

* Hooks: Enable PermissionRequest hooks to process 'always allow' suggestions and apply permission updates
* Fix issue with excessive iTerm notifications

**2.0.52**

November 24, 2025

* Fixed duplicate message display when starting Claude with a command line argument
* Fixed `/usage` command progress bars to fill up as usage increases (instead of showing remaining percentage)
* Fixed image pasting not working on Linux systems running Wayland (now falls back to wl-paste when xclip is unavailable)
* Permit some uses of `$!` in bash commands

**2.0.51**

November 24, 2025

* Added Opus 4.5! [https://www.anthropic.com/news/claude-opus-4-5](https://www.anthropic.com/news/claude-opus-4-5)
* Introducing Claude Code for Desktop: [https://claude.com/download](https://claude.com/download)
* To give you room to try out our new model, we've updated usage limits for Claude Code users. See the Claude Opus 4.5 blog for full details
* Pro users can now purchase extra usage for access to Opus 4.5 in Claude Code
* Plan Mode now builds more precise plans and executes more thoroughly
* Usage limit notifications now easier to understand
* Switched `/usage` back to "% used"
* Fixed handling of thinking errors
* Fixed performance regression

**2.0.50**

November 21, 2025

* Fixed bug preventing calling MCP tools that have nested references in their input schemas
* Silenced a noisy but harmless error during upgrades
* Improved ultrathink text display
* Improved clarity of 5-hour session limit warning message

**2.0.49**

November 21, 2025

* Added readline-style ctrl-y for pasting deleted text
* Improved clarity of usage limit warning message
* Fixed handling of subagent permissions

**2.0.47**

November 19, 2025

* Improved error messages and validation for `claude --teleport`
* Improved error handling in `/usage`
* Fixed race condition with history entry not getting logged at exit
* Fixed Vertex AI configuration not being applied from `settings.json`

**2.0.46**

November 19, 2025

* Fixed image files being reported with incorrect media type when format cannot be detected from metadata

**2.0.45**

November 18, 2025

* Added support for Microsoft Foundry! See [https://code.claude.com/docs/en/azure-ai-foundry](https://code.claude.com/docs/en/azure-ai-foundry)
* Added `PermissionRequest` hook to automatically approve or deny tool permission requests with custom logic
* Send background tasks to Claude Code on the web by starting a message with `&`

**2.0.43**

November 18, 2025

* Added `permissionMode` field for custom agents
* Added `tool_use_id` field to `PreToolUseHookInput` and `PostToolUseHookInput` types
* Added skills frontmatter field to declare skills to auto-load for subagents
* Added the `SubagentStart` hook event
* Fixed nested `CLAUDE.md` files not loading when @-mentioning files
* Fixed duplicate rendering of some messages in the UI
* Fixed some visual flickers
* Fixed NotebookEdit tool inserting cells at incorrect positions when cell IDs matched the pattern `cell-N`

**2.0.42**

November 15, 2025

* Added `agent_id` and `agent_transcript_path` fields to `SubagentStop` hooks.

**2.0.41**

November 14, 2025

**Added**

* Added `model` parameter to prompt-based stop hooks, allowing users to specify a custom model for hook evaluation
* Plugins: Added support for sharing and installing output styles

**Changed**

* ctrl-r history search landing on a slash command no longer cancels the search
* SDK: Support custom timeouts for hooks
* Allow more safe git commands to run without approval
* Teleporting a session from web will automatically set the upstream branch

**6 bug fixes**

* Fixed slash commands from user settings being loaded twice, which could cause rendering issues
* Fixed incorrect labeling of user settings vs project settings in command descriptions
* Fixed crash when plugin command hooks timeout during execution
* Fixed: Bedrock users no longer see duplicate Opus entries in the /model picker when using `--model haiku`
* Fixed broken security documentation links in trust dialogs and onboarding
* Fixed issue where pressing ESC to close the diff modal would also interrupt the model

**2.0.37**

November 11, 2025

* Fixed how idleness is computed for notifications
* Hooks: Added matcher values for Notification hook events
* Output Styles: Added `keep-coding-instructions` option to frontmatter

**2.0.36**

November 7, 2025

* Fixed: DISABLE_AUTOUPDATER environment variable now properly disables package manager update notifications
* Fixed queued messages being incorrectly executed as bash commands
* Fixed input being lost when typing while a queued message is processed

**2.0.35**

November 6, 2025

* Improve fuzzy search results when searching commands
* Improved VS Code extension to respect `chat.fontSize` and `chat.fontFamily` settings throughout the entire UI, and apply font changes immediately without requiring reload
* Added `CLAUDE_CODE_EXIT_AFTER_STOP_DELAY` environment variable to automatically exit SDK mode after a specified idle duration, useful for automated workflows and scripts
* Migrated `ignorePatterns` from project config to deny permissions in the localSettings.
* Fixed menu navigation getting stuck on items with empty string or other falsy values (e.g., in the `/hooks` menu)

**2.0.34**

November 5, 2025

* VSCode Extension: Added setting to configure the initial permission mode for new conversations
* Improved file path suggestion performance with native Rust-based fuzzy finder
* Fixed infinite token refresh loop that caused MCP servers with OAuth (e.g., Slack) to hang during connection
* Fixed memory crash when reading or writing large files (especially base64-encoded images)

**2.0.33**

November 4, 2025

* Native binary installs now launch quicker.
* Fixed `claude doctor` incorrectly detecting Homebrew vs npm-global installations by properly resolving symlinks
* Fixed `claude mcp serve` exposing tools with incompatible outputSchemas

**2.0.32**

November 4, 2025

* Un-deprecate output styles based on community feedback
* Added `companyAnnouncements` setting for displaying announcements on startup
* Fixed hook progress messages not updating correctly during PostToolUse hook execution

**2.0.31**

October 31, 2025

* Windows: native installation uses shift+tab as shortcut for mode switching, instead of alt+m
* Vertex: add support for Web Search on supported models
* VSCode: Adding the respectGitIgnore configuration to include .gitignored files in file searches (defaults to true)
* Fixed a bug with subagents and MCP servers related to "Tool names must be unique" error
* Fixed issue causing `/compact` to fail with `prompt_too_long` by making it respect existing compact boundaries
* Fixed plugin uninstall not removing plugins

**2.0.30**

October 30, 2025

**Added**

* Added helpful hint to run `security unlock-keychain` when encountering API key errors on macOS with locked keychain
* Added `allowUnsandboxedCommands` sandbox setting to disable the dangerouslyDisableSandbox escape hatch at policy level
* Added `disallowedTools` field to custom agent definitions for explicit tool blocking
* Added prompt-based stop hooks
* VSCode: Added respectGitIgnore configuration to include .gitignored files in file searches (defaults to true)

**Changed**

* Enabled SSE MCP servers on native build
* Deprecated output styles. Review options in `/output-style` and use --system-prompt-file, --system-prompt, --append-system-prompt, CLAUDE.md, or plugins instead
* Removed support for custom ripgrep configuration, resolving an issue where Search returns no results and config discovery fails
* VSCode: Restored selection indicator in input footer showing current file or code selection status

**7 bug fixes**

* Fixed Explore agent creating unwanted .md investigation files during codebase exploration
* Fixed a bug where `/context` would sometimes fail with "max_tokens must be greater than thinking.budget_tokens" error message
* Fixed `--mcp-config` flag to correctly override file-based MCP configurations
* Fixed bug that saved session permissions to local settings
* Fixed MCP tools not being available to sub-agents
* Fixed hooks and plugins not executing when using --dangerously-skip-permissions flag
* Fixed delay when navigating through typeahead suggestions with arrow keys

**2.0.28**

October 27, 2025

* Plan mode: introduced new Plan subagent
* Subagents: claude can now choose to resume subagents
* Subagents: claude can dynamically choose the model used by its subagents
* SDK: added --max-budget-usd flag
* Discovery of custom slash commands, subagents, and output styles no longer respects .gitignore
* Stop `/terminal-setup` from adding backslash to `Shift + Enter` in VS Code
* Add branch and tag support for git-based plugins and marketplaces using fragment syntax (e.g., `owner/repo#branch`)
* Fixed a bug where macOS permission prompts would show up upon initial launch when launching from home directory
* Various other bug fixes

**2.0.27**

October 24, 2025

* New UI for permission prompts
* Added current branch filtering and search to session resume screen for easier navigation
* Fixed directory @-mention causing "No assistant message found" error
* VSCode Extension: Add config setting to include .gitignored files in file searches
* VSCode Extension: Bug fixes for unrelated 'Warmup' conversations, and configuration/settings occasionally being reset to defaults

**2.0.25**

October 21, 2025

* Removed legacy SDK entrypoint. Please migrate to @anthropic-ai/claude-agent-sdk for future SDK updates: [https://platform.claude.com/docs/en/agent-sdk/migration-guide](https://platform.claude.com/docs/en/agent-sdk/migration-guide)

**2.0.24**

October 20, 2025

* Fixed a bug where project-level skills were not loading when --setting-sources 'project' was specified
* Claude Code Web: Support for Web -> CLI teleport
* Sandbox: Releasing a sandbox mode for the BashTool on Linux & Mac
* Bedrock: Display awsAuthRefresh output when auth is required

**2.0.22**

October 17, 2025

* Fixed content layout shift when scrolling through slash commands
* IDE: Add toggle to enable/disable thinking.
* Fix bug causing duplicate permission prompts with parallel tool calls
* Add support for enterprise managed MCP allowlist and denylist

**2.0.21**

October 18, 2025

* Support MCP `structuredContent` field in tool responses
* Added an interactive question tool
* Claude will now ask you questions more often in plan mode
* Added Haiku 4.5 as a model option for Pro users
* Fixed an issue where queued commands don't have access to previous messages' output

**2.0.20**

October 16, 2025

* Added support for Claude Skills

**2.0.19**

October 15, 2025

* Auto-background long-running bash commands instead of killing them. Customize with BASH_DEFAULT_TIMEOUT_MS
* Fixed a bug where Haiku was unnecessarily called in print mode

**2.0.17**

October 15, 2025

* Added Haiku 4.5 to model selector!
* Haiku 4.5 automatically uses Sonnet in plan mode, and Haiku for execution (i.e. SonnetPlan by default)
* 3P (Bedrock and Vertex) are not automatically upgraded yet. Manual upgrading can be done through setting `ANTHROPIC_DEFAULT_HAIKU_MODEL`
* Introducing the Explore subagent. Powered by Haiku it'll search through your codebase efficiently to save context!
* OTEL: support HTTP_PROXY and HTTPS_PROXY
* `CLAUDE_CODE_DISABLE_NONESSENTIAL_TRAFFIC` now disables release notes fetching

**2.0.15**

October 14, 2025

* Fixed bug with resuming where previously created files needed to be read again before writing
* Fixed bug with `-p` mode where @-mentioned files needed to be read again before writing

**2.0.14**

October 10, 2025

* Fix @-mentioning MCP servers to toggle them on/off
* Improve permission checks for bash with inline env vars
* Fix ultrathink + thinking toggle
* Reduce unnecessary logins
* Document --system-prompt
* Several improvements to rendering
* Plugins UI polish

**2.0.13**

October 9, 2025

* Fixed `/plugin` not working on native build

**2.0.12**

October 9, 2025

**Changed**

* **Plugin System Released**: Extend Claude Code with custom commands, agents, hooks, and MCP servers from marketplaces
* `/plugin install`, `/plugin enable/disable`, `/plugin marketplace` commands for plugin management
* Repository-level plugin configuration via `extraKnownMarketplaces` for team collaboration
* `/plugin validate` command for validating plugin structure and configuration
* Plugin announcement blog post at [https://www.anthropic.com/news/claude-code-plugins](https://www.anthropic.com/news/claude-code-plugins)
* Plugin documentation available at [https://code.claude.com/docs/en/plugins](https://code.claude.com/docs/en/plugins)
* Comprehensive error messages and diagnostics via `/doctor` command
* Avoid flickering in `/model` selector
* Improvements to `/help`
* Avoid mentioning hooks in `/resume` summaries
* Changes to the "verbose" setting in `/config` now persist across sessions

**2.0.11**

October 8, 2025

* Reduced system prompt size by 1.4k tokens
* IDE: Fixed keyboard shortcuts and focus issues for smoother interaction
* Fixed Opus fallback rate limit errors appearing incorrectly
* Fixed /add-dir command selecting wrong default tab

**2.0.10**

October 8, 2025

* Rewrote terminal renderer for buttery smooth UI
* Enable/disable MCP servers by @mentioning, or in /mcp
* Added tab completion for shell commands in bash mode
* PreToolUse hooks can now modify tool inputs
* Press Ctrl-G to edit your prompt in your system's configured text editor
* Fixes for bash permission checks with environment variables in the command

**2.0.9**

October 6, 2025

* Fix regression where bash backgrounding stopped working

**2.0.8**

October 4, 2025

* Update Bedrock default Sonnet model to `global.anthropic.claude-sonnet-4-5-20250929-v1:0`
* IDE: Add drag-and-drop support for files and folders in chat
* /context: Fix counting for thinking blocks
* Improve message rendering for users with light themes on dark terminals
* Remove deprecated .claude.json allowedTools, ignorePatterns, env, and todoFeatureEnabled config options (instead, configure these in your settings.json)

**2.0.5**

October 4, 2025

* IDE: Fix IME unintended message submission with Enter and Tab
* IDE: Add "Open in Terminal" link in login screen
* Fix unhandled OAuth expiration 401 API errors
* SDK: Added SDKUserMessageReplay.isReplay to prevent duplicate messages

**2.0.1**

September 30, 2025

* Skip Sonnet 4.5 default model setting change for Bedrock and Vertex
* Various bug fixes and presentation improvements

**2.0.0**

September 29, 2025

**Added**

* New native VS Code extension
* Add subagents dynamically with `--agents` flag

**Changed**

* Fresh coat of paint throughout the whole app
* /rewind a conversation to undo code changes
* /usage command to see plan limits
* Tab to toggle thinking (sticky across sessions)
* Ctrl-R to search history
* Unshipped claude config command
* Hooks: Reduced PostToolUse 'tool_use' ids were found without 'tool_result' blocks errors
* SDK: The Claude Code SDK is now the Claude Agent SDK

**1.0.126**

September 26, 2025

* Enable /context command for Bedrock and Vertex
* Add mTLS support for HTTP-based OpenTelemetry exporters

**1.0.124**

September 25, 2025

* Set `CLAUDE_BASH_NO_LOGIN` environment variable to 1 or true to to skip login shell for BashTool
* Fix Bedrock and Vertex environment variables evaluating all strings as truthy
* No longer inform Claude of the list of allowed tools when permission is denied
* Fixed security vulnerability in Bash tool permission checks
* Improved VSCode extension performance for large files

**1.0.123**

September 23, 2025

* Bash permission rules now support output redirections when matching (e.g., `Bash(python:*)` matches `python script.py > output.txt`)
* Fixed thinking mode triggering on negation phrases like "don't think"
* Fixed rendering performance degradation during token streaming
* Added SlashCommand tool, which enables Claude to invoke your slash commands. [https://code.claude.com/docs/en/slash-commands#SlashCommand-tool](https://code.claude.com/docs/en/slash-commands#SlashCommand-tool)
* Enhanced BashTool environment snapshot logging
* Fixed a bug where resuming a conversation in headless mode would sometimes enable thinking unnecessarily
* Migrated --debug logging to a file, to enable easy tailing & filtering

**1.0.120**

September 19, 2025

* Fix input lag during typing, especially noticeable with large prompts
* Improved VSCode extension command registry and sessions dialog user experience
* Enhanced sessions dialog responsiveness and visual feedback
* Fixed IDE compatibility issue by removing worktree support check
* Fixed security vulnerability where Bash tool permission checks could be bypassed using prefix matching

**1.0.119**

September 19, 2025

* Fix Windows issue where process visually freezes on entering interactive mode
* Support dynamic headers for MCP servers via headersHelper configuration
* Fix thinking mode not working in headless sessions
* Fix slash commands now properly update allowed tools instead of replacing them

**1.0.117**

September 19, 2025

* Add Ctrl-R history search to recall previous commands like bash/zsh
* Fix input lag while typing, especially on Windows
* Add sed command to auto-allowed commands in acceptEdits mode
* Fix Windows PATH comparison to be case-insensitive for drive letters
* Add permissions management hint to /add-dir output

**1.0.115**

September 16, 2025

* Improve thinking mode display with enhanced visual effects
* Type /t to temporarily disable thinking mode in your prompt
* Improve path validation for glob and grep tools
* Show condensed output for post-tool hooks to reduce visual clutter
* Fix visual feedback when loading state completes
* Improve UI consistency for permission request dialogs

**1.0.113**

September 13, 2025

* Deprecated piped input in interactive mode
* Move Ctrl+R keybinding for toggling transcript to Ctrl+O

**1.0.112**

September 12, 2025

* Transcript mode (Ctrl+R): Added the model used to generate each assistant message
* Addressed issue where some Claude Max users were incorrectly recognized as Claude Pro users
* Hooks: Added systemMessage support for SessionEnd hooks
* Added `spinnerTipsEnabled` setting to disable spinner tips
* IDE: Various improvements and bug fixes

**1.0.111**

September 10, 2025

* /model now validates provided model names
* Fixed Bash tool crashes caused by malformed shell syntax parsing

**1.0.110**

September 10, 2025

* /terminal-setup command now supports WezTerm
* MCP: OAuth tokens now proactively refresh before expiration
* Fixed reliability issues with background Bash processes

**1.0.109**

September 9, 2025

* SDK: Added partial message streaming support via `--include-partial-messages` CLI flag

**1.0.106**

September 5, 2025

* Windows: Fixed path permission matching to consistently use POSIX format (e.g., `Read(//c/Users/...)`)

**1.0.97**

August 29, 2025

* Settings: /doctor now validates permission rule syntax and suggests corrections

**1.0.94**

August 27, 2025

* Vertex: add support for global endpoints for supported models
* /memory command now allows direct editing of all imported memory files
* SDK: Add custom tools as callbacks
* Added /todos command to list current todo items

**1.0.93**

August 26, 2025

* Windows: Add alt + v shortcut for pasting images from clipboard
* Support NO_PROXY environment variable to bypass proxy for specified hostnames and IPs

**1.0.90**

August 25, 2025

* Settings file changes take effect immediately - no restart required

**1.0.88**

August 22, 2025

* Fixed issue causing "OAuth authentication is currently not supported"
* Status line input now includes `exceeds_200k_tokens`
* Fixed incorrect usage tracking in /cost.
* Introduced `ANTHROPIC_DEFAULT_SONNET_MODEL` and `ANTHROPIC_DEFAULT_OPUS_MODEL` for controlling model aliases opusplan, opus, and sonnet.
* Bedrock: Updated default Sonnet model to Sonnet 4

**1.0.86**

August 22, 2025

* Added /context to help users self-serve debug context issues
* SDK: Added UUID support for all SDK messages
* SDK: Added `--replay-user-messages` to replay user messages back to stdout

**1.0.85**

August 19, 2025

* Status line input now includes session cost info
* Hooks: Introduced SessionEnd hook

**1.0.84**

August 18, 2025

* Fix tool_use/tool_result id mismatch error when network is unstable
* Fix Claude sometimes ignoring real-time steering when wrapping up a task
* @-mention: Add \~/.claude/\* files to suggestions for easier agent, output style, and slash command editing
* Use built-in ripgrep by default; to opt out of this behavior, set USE_BUILTIN_RIPGREP=0

**1.0.83**

August 18, 2025

* @-mention: Support files with spaces in path
* New shimmering spinner

**1.0.82**

August 16, 2025

* SDK: Add request cancellation support
* SDK: New additionalDirectories option to search custom paths, improved slash command processing
* Settings: Validation prevents invalid fields in .claude/settings.json files
* MCP: Improve tool name consistency
* Bash: Fix crash when Claude tries to automatically read large files

**1.0.81**

August 14, 2025

* Released output styles, including new built-in educational output styles "Explanatory" and "Learning". Docs: [https://code.claude.com/docs/en/output-styles](https://code.claude.com/docs/en/output-styles)
* Agents: Fix custom agent loading when agent files are unparsable

**1.0.80**

August 14, 2025

* UI improvements: Fix text contrast for custom subagent colors and spinner rendering issues

**1.0.77**

August 14, 2025

* Bash tool: Fix heredoc and multiline string escaping, improve stderr redirection handling
* SDK: Add session support and permission denial tracking
* Fix token limit errors in conversation summarization
* Opus Plan Mode: New setting in `/model` to run Opus only in plan mode, Sonnet otherwise

**1.0.73**

August 11, 2025

* MCP: Support multiple config files with `--mcp-config file1.json file2.json`
* MCP: Press Esc to cancel OAuth authentication flows
* Bash: Improved command validation and reduced false security warnings
* UI: Enhanced spinner animations and status line visual hierarchy
* Linux: Added support for Alpine and musl-based distributions (requires separate ripgrep installation)

**1.0.72**

August 11, 2025

* Ask permissions: have Claude Code always ask for confirmation to use specific tools with /permissions

**1.0.71**

August 7, 2025

* Background commands: (Ctrl-b) to run any Bash command in the background so Claude can keep working (great for dev servers, tailing logs, etc.)
* Customizable status line: add your terminal prompt to Claude Code with /statusline

**1.0.70**

August 7, 2025

* Performance: Optimized message rendering for better performance with large contexts
* Windows: Fixed native file search, ripgrep, and subagent functionality
* Added support for @-mentions in slash command arguments

**1.0.69**

August 5, 2025

* Upgraded Opus to version 4.1

**1.0.68**

August 4, 2025

* Fix incorrect model names being used for certain commands like `/pr-comments`
* Windows: improve permissions checks for allow / deny tools and project trust. This may create a new project entry in `.claude.json` - manually merge the history field if desired.
* Windows: improve sub-process spawning to eliminate "No such file or directory" when running commands like pnpm
* Enhanced /doctor command with CLAUDE.md and MCP tool context for self-serve debugging
* SDK: Added canUseTool callback support for tool confirmation
* Added `disableAllHooks` setting
* Improved file suggestions performance in large repos

**1.0.65**

July 31, 2025

* IDE: Fixed connection stability issues and error handling for diagnostics
* Windows: Fixed shell environment setup for users without .bashrc files

**1.0.64**

July 30, 2025

* Agents: Added model customization support - you can now specify which model an agent should use
* Agents: Fixed unintended access to the recursive agent tool
* Hooks: Added systemMessage field to hook JSON output for displaying warnings and context
* SDK: Fixed user input tracking across multi-turn conversations
* Added hidden files to file search and @-mention suggestions

**1.0.63**

July 29, 2025

* Windows: Fixed file search, @agent mentions, and custom slash commands functionality

**1.0.62**

July 28, 2025

* Added @-mention support with typeahead for custom agents. @`<your-custom-agent>` to invoke it
* Hooks: Added SessionStart hook for new session initialization
* /add-dir command now supports typeahead for directory paths
* Improved network connectivity check reliability

**1.0.61**

July 25, 2025

* Transcript mode (Ctrl+R): Changed Esc to exit transcript mode rather than interrupt
* Settings: Added `--settings` flag to load settings from a JSON file
* Settings: Fixed resolution of settings files paths that are symlinks
* OTEL: Fixed reporting of wrong organization after authentication changes
* Slash commands: Fixed permissions checking for allowed-tools with Bash
* IDE: Added support for pasting images in VSCode MacOS using ⌘+V
* IDE: Added `CLAUDE_CODE_AUTO_CONNECT_IDE=false` for disabling IDE auto-connection
* Added `CLAUDE_CODE_SHELL_PREFIX` for wrapping Claude and user-provided shell commands run by Claude Code

**1.0.60**

July 24, 2025

* You can now create custom subagents for specialized tasks! Run /agents to get started

**1.0.59**

July 23, 2025

* SDK: Added tool confirmation support with canUseTool callback
* SDK: Allow specifying env for spawned process
* Hooks: Exposed PermissionDecision to hooks (including "ask")
* Hooks: UserPromptSubmit now supports additionalContext in advanced JSON output
* Fixed issue where some Max users that specified Opus would still see fallback to Sonnet

**1.0.58**

July 23, 2025

* Added support for reading PDFs
* MCP: Improved server health status display in 'claude mcp list'
* Hooks: Added CLAUDE_PROJECT_DIR env var for hook commands

**1.0.57**

July 23, 2025

* Added support for specifying a model in slash commands
* Improved permission messages to help Claude understand allowed tools
* Fix: Remove trailing newlines from bash output in terminal wrapping

**1.0.56**

July 23, 2025

* Windows: Enabled shift+tab for mode switching on versions of Node.js that support terminal VT mode
* Fixes for WSL IDE detection
* Fix an issue causing awsRefreshHelper changes to .aws directory not to be picked up

**1.0.55**

July 23, 2025

* Clarified knowledge cutoff for Opus 4 and Sonnet 4 models
* Windows: fixed Ctrl+Z crash
* SDK: Added ability to capture error logging
* Add --system-prompt-file option to override system prompt in print mode

**1.0.54**

July 19, 2025

* Hooks: Added UserPromptSubmit hook and the current working directory to hook inputs
* Custom slash commands: Added argument-hint to frontmatter
* Windows: OAuth uses port 45454 and properly constructs browser URL
* Windows: mode switching now uses alt + m, and plan mode renders properly
* Shell: Switch to in-memory shell snapshot to fix file-related errors

**1.0.53**

July 18, 2025

* Updated @-mention file truncation from 100 lines to 2000 lines
* Add helper script settings for AWS token refresh: awsAuthRefresh (for foreground operations like aws sso login) and awsCredentialExport (for background operation with STS-like response).

**1.0.52**

July 18, 2025

* Added support for MCP server instructions

**1.0.51**

July 11, 2025

* Added support for native Windows (requires Git for Windows)
* Added support for Bedrock API keys through environment variable AWS_BEARER_TOKEN_BEDROCK
* Settings: /doctor can now help you identify and fix invalid setting files
* `--append-system-prompt` can now be used in interactive mode, not just --print/-p.
* Increased auto-compact warning threshold from 60% to 80%
* Fixed an issue with handling user directories with spaces for shell snapshots
* OTEL resource now includes os.type, os.version, host.arch, and wsl.version (if running on Windows Subsystem for Linux)
* Custom slash commands: Fixed user-level commands in subdirectories
* Plan mode: Fixed issue where rejected plan from sub-task would get discarded

**1.0.48**

July 10, 2025

* Fixed a bug in v1.0.45 where the app would sometimes freeze on launch
* Added progress messages to Bash tool based on the last 5 lines of command output
* Added expanding variables support for MCP server configuration
* Moved shell snapshots from /tmp to \~/.claude for more reliable Bash tool calls
* Improved IDE extension path handling when Claude Code runs in WSL
* Hooks: Added a PreCompact hook
* Vim mode: Added c, f/F, t/T

**1.0.45**

July 10, 2025

* Redesigned Search (Grep) tool with new tool input parameters and features
* Disabled IDE diffs for notebook files, fixing "Timeout waiting after 1000ms" error
* Fixed config file corruption issue by enforcing atomic writes
* Updated prompt input undo to Ctrl+\_ to avoid breaking existing Ctrl+U behavior, matching zsh's undo shortcut
* Stop Hooks: Fixed transcript path after /clear and fixed triggering when loop ends with tool call
* Custom slash commands: Restored namespacing in command names based on subdirectories. For example, .claude/commands/frontend/component.md is now /frontend:component, not /component.

**1.0.44**

July 7, 2025

* New /export command lets you quickly export a conversation for sharing
* MCP: resource_link tool results are now supported
* MCP: tool annotations and tool titles now display in /mcp view
* Changed Ctrl+Z to suspend Claude Code. Resume by running `fg`. Prompt input undo is now Ctrl+U.

**1.0.43**

July 3, 2025

* Fixed a bug where the theme selector was saving excessively
* Hooks: Added EPIPE system error handling

**1.0.42**

July 3, 2025

* Added tilde (`~`) expansion support to `/add-dir` command

**1.0.41**

July 3, 2025

* Hooks: Split Stop hook triggering into Stop and SubagentStop
* Hooks: Enabled optional timeout configuration for each command
* Hooks: Added "hook_event_name" to hook input
* Fixed a bug where MCP tools would display twice in tool list
* New tool parameters JSON for Bash tool in `tool_decision` event

**1.0.40**

July 3, 2025

* Fixed a bug causing API connection errors with UNABLE_TO_GET_ISSUER_CERT_LOCALLY if `NODE_EXTRA_CA_CERTS` was set

**1.0.39**

July 3, 2025

* New Active Time metric in OpenTelemetry logging

**1.0.38**

June 30, 2025

* Released hooks. Special thanks to community input in [https://github.com/anthropics/claude-code/issues/712](https://github.com/anthropics/claude-code/issues/712). Docs: [https://code.claude.com/docs/en/hooks](https://code.claude.com/docs/en/hooks)

**1.0.37**

June 30, 2025

* Remove ability to set `Proxy-Authorization` header via ANTHROPIC_AUTH_TOKEN or apiKeyHelper

**1.0.36**

June 30, 2025

* Web search now takes today's date into context
* Fixed a bug where stdio MCP servers were not terminating properly on exit

**1.0.35**

June 25, 2025

* Added support for MCP OAuth Authorization Server discovery

**1.0.34**

June 24, 2025

* Fixed a memory leak causing a MaxListenersExceededWarning message to appear

**1.0.33**

June 24, 2025

* Improved logging functionality with session ID support
* Added prompt input undo functionality (Ctrl+Z and vim 'u' command)
* Improvements to plan mode

**1.0.32**

June 24, 2025

* Updated loopback config for litellm
* Added forceLoginMethod setting to bypass login selection screen

**1.0.31**

June 24, 2025

* Fixed a bug where \~/.claude.json would get reset when file contained invalid JSON

**1.0.30**

June 24, 2025

* Custom slash commands: Run bash output, @-mention files, enable thinking with thinking keywords
* Improved file path autocomplete with filename matching
* Added timestamps in Ctrl-r mode and fixed Ctrl-c handling
* Enhanced jq regex support for complex filters with pipes and select

**1.0.29**

June 24, 2025

* Improved CJK character support in cursor navigation and rendering

**1.0.28**

June 24, 2025

* Slash commands: Fix selector display during history navigation
* Resizes images before upload to prevent API size limit errors
* Added XDG_CONFIG_HOME support to configuration directory
* Performance optimizations for memory usage
* New attributes (terminal.type, language) in OpenTelemetry logging

**1.0.27**

June 18, 2025

* Streamable HTTP MCP servers are now supported
* Remote MCP servers (SSE and HTTP) now support OAuth
* MCP resources can now be @-mentioned
* /resume slash command to switch conversations within Claude Code

**1.0.25**

June 16, 2025

* Slash commands: moved "project" and "user" prefixes to descriptions
* Slash commands: improved reliability for command discovery
* Improved support for Ghostty
* Improved web search reliability

**1.0.24**

June 16, 2025

* Improved /mcp output
* Fixed a bug where settings arrays got overwritten instead of merged

**1.0.23**

June 16, 2025

* Released TypeScript SDK: import @anthropic-ai/claude-code to get started
* Released Python SDK: pip install claude-code-sdk to get started

**1.0.22**

June 12, 2025

* SDK: Renamed `total_cost` to `total_cost_usd`

**1.0.21**

June 12, 2025

* Improved editing of files with tab-based indentation
* Fix for tool_use without matching tool_result errors
* Fixed a bug where stdio MCP server processes would linger after quitting Claude Code

**1.0.18**

June 9, 2025

* Added --add-dir CLI argument for specifying additional working directories
* Added streaming input support without require -p flag
* Improved startup performance and session storage performance
* Added CLAUDE_BASH_MAINTAIN_PROJECT_WORKING_DIR environment variable to freeze working directory for bash commands
* Added detailed MCP server tools display (/mcp)
* MCP authentication and permission improvements
* Added auto-reconnection for MCP SSE connections on disconnect
* Fixed issue where pasted content was lost when dialogs appeared

**1.0.17**

June 9, 2025

* We now emit messages from sub-tasks in -p mode (look for the parent_tool_use_id property)
* Fixed crashes when the VS Code diff tool is invoked multiple times quickly
* MCP server list UI improvements
* Update Claude Code process title to display "claude" instead of "node"

**1.0.11**

June 4, 2025

* Claude Code can now also be used with a Claude Pro subscription
* Added /upgrade for smoother switching to Claude Max plans
* Improved UI for authentication from API keys and Bedrock/Vertex/external auth tokens
* Improved shell configuration error handling
* Improved todo list handling during compaction

**1.0.10**

June 4, 2025

* Added markdown table support
* Improved streaming performance

**1.0.8**

June 2, 2025

* Fixed Vertex AI region fallback when using CLOUD_ML_REGION
* Increased default otel interval from 1s -> 5s
* Fixed edge cases where MCP_TIMEOUT and MCP_TOOL_TIMEOUT weren't being respected
* Fixed a regression where search tools unnecessarily asked for permissions
* Added support for triggering thinking non-English languages
* Improved compacting UI

**1.0.7**

June 2, 2025

* Renamed /allowed-tools -> /permissions
* Migrated allowedTools and ignorePatterns from .claude.json -> settings.json
* Deprecated claude config commands in favor of editing settings.json
* Fixed a bug where --dangerously-skip-permissions sometimes didn't work in --print mode
* Improved error handling for /install-github-app
* Bugfixes, UI polish, and tool reliability improvements

**1.0.6**

June 2, 2025

* Improved edit reliability for tab-indented files
* Respect CLAUDE_CONFIG_DIR everywhere
* Reduced unnecessary tool permission prompts
* Added support for symlinks in @file typeahead
* Bugfixes, UI polish, and tool reliability improvements

**1.0.4**

May 28, 2025

* Fixed a bug where MCP tool errors weren't being parsed correctly

**1.0.1**

May 22, 2025

* Added `DISABLE_INTERLEAVED_THINKING` to give users the option to opt out of interleaved thinking.
* Improved model references to show provider-specific names (Sonnet 3.7 for Bedrock, Sonnet 4 for Console)
* Updated documentation links and OAuth process descriptions

**1.0.0**

May 22, 2025

* Claude Code is now generally available
* Introducing Sonnet 4 and Opus 4 models

**0.2.125**

May 21, 2025

* Breaking change: Bedrock ARN passed to `ANTHROPIC_MODEL` or `ANTHROPIC_SMALL_FAST_MODEL` should no longer contain an escaped slash (specify `/` instead of `%2F`)
* Removed `DEBUG=true` in favor of `ANTHROPIC_LOG=debug`, to log all requests

**0.2.117**

May 17, 2025

* Breaking change: --print JSON output now returns nested message objects, for forwards-compatibility as we introduce new metadata fields
* Introduced settings.cleanupPeriodDays
* Introduced CLAUDE_CODE_API_KEY_HELPER_TTL_MS env var
* Introduced --debug mode

**0.2.108**

May 13, 2025

* You can now send messages to Claude while it works to steer Claude in real-time
* Introduced BASH_DEFAULT_TIMEOUT_MS and BASH_MAX_TIMEOUT_MS env vars
* Fixed a bug where thinking was not working in -p mode
* Fixed a regression in /cost reporting
* Deprecated MCP wizard interface in favor of other MCP commands
* Lots of other bugfixes and improvements

**0.2.107**

May 9, 2025

* CLAUDE.md files can now import other files. Add @path/to/file.md to ./CLAUDE.md to load additional files on launch

**0.2.106**

May 9, 2025

* MCP SSE server configs can now specify custom headers
* Fixed a bug where MCP permission prompt didn't always show correctly

**0.2.105**

May 8, 2025

* Claude can now search the web
* Moved system & account status to /status
* Added word movement keybindings for Vim
* Improved latency for startup, todo tool, and file edits

**0.2.102**

May 5, 2025

* Improved thinking triggering reliability
* Improved @mention reliability for images and folders
* You can now paste multiple large chunks into one prompt

**0.2.100**

May 2, 2025

* Fixed a crash caused by a stack overflow error
* Made db storage optional; missing db support disables --continue and --resume

**0.2.98**

May 1, 2025

* Fixed an issue where auto-compact was running twice

**0.2.96**

May 1, 2025

* Claude Code can now also be used with a Claude Max subscription ([https://claude.ai/upgrade](https://claude.ai/upgrade))

**0.2.93**

April 30, 2025

* Resume conversations from where you left off from with "claude --continue" and "claude --resume"
* Claude now has access to a Todo list that helps it stay on track and be more organized

**0.2.82**

April 25, 2025

* Added support for --disallowedTools
* Renamed tools for consistency: LSTool -> LS, View -> Read, etc.

**0.2.75**

April 21, 2025

* Hit Enter to queue up additional messages while Claude is working
* Drag in or copy/paste image files directly into the prompt
* @-mention files to directly add them to context
* Run one-off MCP servers with `claude --mcp-config <path-to-file>`
* Improved performance for filename auto-complete

**0.2.74**

April 18, 2025

* Added support for refreshing dynamically generated API keys (via apiKeyHelper), with a 5 minute TTL
* Task tool can now perform writes and run bash commands

**0.2.72**

April 18, 2025

* Updated spinner to indicate tokens loaded and tool usage

**0.2.70**

April 17, 2025

* Network commands like curl are now available for Claude to use
* Claude can now run multiple web queries in parallel
* Pressing ESC once immediately interrupts Claude in Auto-accept mode

**0.2.69**

April 17, 2025

* Fixed UI glitches with improved Select component behavior
* Enhanced terminal output display with better text truncation logic

**0.2.67**

April 17, 2025

* Shared project permission rules can be saved in .claude/settings.json

**0.2.66**

April 17, 2025

* Print mode (-p) now supports streaming output via --output-format=stream-json
* Fixed issue where pasting could trigger memory or bash mode unexpectedly

**0.2.63**

April 17, 2025

* Fixed an issue where MCP tools were loaded twice, which caused tool call errors

**0.2.61**

April 2, 2025

* Navigate menus with vim-style keys (j/k) or bash/emacs shortcuts (Ctrl+n/p) for faster interaction
* Enhanced image detection for more reliable clipboard paste functionality
* Fixed an issue where ESC key could crash the conversation history selector

**0.2.59**

April 2, 2025

* Copy+paste images directly into your prompt
* Improved progress indicators for bash and fetch tools
* Bugfixes for non-interactive mode (-p)

**0.2.54**

April 2, 2025

* Quickly add to Memory by starting your message with '#'
* Press ctrl+r to see full output for long tool results
* Added support for MCP SSE transport

**0.2.53**

April 2, 2025

* New web fetch tool lets Claude view URLs that you paste in
* Fixed a bug with JPEG detection

**0.2.50**

April 2, 2025

* New MCP "project" scope now allows you to add MCP servers to .mcp.json files and commit them to your repository

**0.2.49**

April 2, 2025

* Previous MCP server scopes have been renamed: previous "project" scope is now "local" and "global" scope is now "user"

**0.2.47**

April 2, 2025

* Press Tab to auto-complete file and folder names
* Press Shift + Tab to toggle auto-accept for file edits
* Automatic conversation compaction for infinite conversation length (toggle with /config)

**0.2.44**

April 2, 2025

* Ask Claude to make a plan with thinking mode: just say 'think' or 'think harder' or even 'ultrathink'

**0.2.41**

April 2, 2025

* MCP server startup timeout can now be configured via MCP_TIMEOUT environment variable
* MCP server startup no longer blocks the app from starting up

**0.2.37**

April 2, 2025

* New /release-notes command lets you view release notes at any time
* `claude config add/remove` commands now accept multiple values separated by commas or spaces

**0.2.36**

April 2, 2025

* Import MCP servers from Claude Desktop with `claude mcp add-from-claude-desktop`
* Add MCP servers as JSON strings with `claude mcp add-json <n> <json>`

**0.2.34**

April 2, 2025

* Vim bindings for text input - enable with /vim or /config

**0.2.32**

April 2, 2025

* Interactive MCP setup wizard: Run "claude mcp add" to add MCP servers with a step-by-step interface
* Fix for some PersistentShell issues

**0.2.31**

April 2, 2025

* Custom slash commands: Markdown files in .claude/commands/ directories now appear as custom slash commands to insert prompts into your conversation
* MCP debug mode: Run with --mcp-debug flag to get more information about MCP server errors

**0.2.30**

April 2, 2025

* Added ANSI color theme for better terminal compatibility
* Fixed issue where slash command arguments weren't being sent properly
* (Mac-only) API keys are now stored in macOS Keychain

**0.2.26**

April 2, 2025

* New /approved-tools command for managing tool permissions
* Word-level diff display for improved code readability
* Fuzzy matching for slash commands

**0.2.21**

April 2, 2025

* Fuzzy matching for /commands