# Push events into a running session with channels
Source: https://code.claude.com/docs/en/channels

Use channels to push messages, alerts, and webhooks into your Claude Code session from an MCP server. Forward CI results, chat messages, and monitoring events so Claude can react while you're away.

> [!NOTE]
>
> Channels are in [research preview](#research-preview). They require Anthropic authentication through claude.ai or a Console API key, and are not available on Amazon Bedrock, Google Cloud's Agent Platform, or Microsoft Foundry. Team and Enterprise organizations must [explicitly enable them](#enterprise-controls).
>
> To use channels, keep [feature-flag fetching](/docs/en/env-vars#features-that-need-feature-flag-fetching) on.

A channel is an MCP server that pushes events into your running Claude Code session, so Claude can react to things that happen while you're not at the terminal. Channels can be two-way: Claude reads the event and replies back through the same channel, like a chat bridge. Events only arrive while the session is open, so for an always-on setup you run Claude in a background process or persistent terminal.

Unlike integrations that spawn a fresh cloud session or wait to be polled, the event arrives in the session you already have open: see [how channels compare](#how-channels-compare).

You install a channel as a plugin and configure it with your own credentials. Telegram, Discord, and iMessage are included in the research preview.

When Claude replies through a channel, you see the inbound message in your terminal but not the reply text. The terminal shows the tool call and a confirmation (like "sent"), and the actual reply appears on the other platform.

If you manage a Team, Enterprise, or Console organization, see [Enable channels for your organization](#enterprise-controls). To build your own channel, see the [Channels reference](/docs/en/channels-reference).

## Supported channels

Each supported channel is a plugin that requires [Bun](https://bun.sh). For a hands-on demo of the plugin flow before connecting a real platform, try the [fakechat quickstart](#quickstart).

> [tab] Telegram
>
> View the full [Telegram plugin source](https://github.com/anthropics/claude-plugins-official/tree/main/external_plugins/telegram).
>
> **1. Create a Telegram bot**
>
> Open [BotFather](https://t.me/BotFather) in Telegram and send `/newbot`. Give it a display name and a unique username ending in `bot`. Copy the token BotFather returns.
>
> **2. Install the plugin**
>
> To install the Telegram plugin, run `claude` in your terminal, then paste this command at the Claude Code prompt:
>
> ```
> /plugin install telegram@claude-plugins-official
> ```
>
> In the panel that opens, select **Install for you (user scope)** to have the plugin in all your projects. The install is done when you see `Plugin is now active.`
>
> To fix an install error, search for its message in [Troubleshoot plugins](/docs/en/plugins/troubleshooting).
>
> **3. Configure your token**
>
> Run the configure command with the token from BotFather:
>
> ```
> /telegram:configure <token>
> ```
>
> This saves it to `~/.claude/channels/telegram/.env`. You can also set `TELEGRAM_BOT_TOKEN` in your shell environment before launching Claude Code.
>
> **4. Restart with channels enabled**
>
> To let messages to your bot reach the session, exit Claude Code and restart with the channel flag:
>
> ```bash theme={null}
> claude --channels plugin:telegram@claude-plugins-official
> ```
>
> Then, to start the plugin's [MCP server](/docs/en/mcp#plugin-provided-mcp-servers) with your token, reconnect it at the Claude Code prompt:
>
> ```
> /mcp reconnect plugin:telegram:telegram
> ```
>
> You see `Reconnected to plugin:telegram:telegram` when it starts.
>
> **5. Pair your account**
>
> Open Telegram and send any message to your bot. The bot replies with a pairing code.
>
> > [!NOTE]
> >
> > If your bot doesn't respond, make sure Claude Code is running with `--channels` from the previous step.
>
> Back in Claude Code, run:
>
> ```
> /telegram:access pair <code>
> ```
>
> Then lock down access so only your account can send direct messages:
>
> ```
> /telegram:access policy allowlist
> ```

> [tab] Discord
>
> View the full [Discord plugin source](https://github.com/anthropics/claude-plugins-official/tree/main/external_plugins/discord).
>
> **1. Create a Discord bot**
>
> Go to the [Discord Developer Portal](https://discord.com/developers/applications), click **New Application**, and name it. In the **Bot** section, create a username, then click **Reset Token** and copy the token.
>
> **2. Enable Message Content Intent**
>
> In your bot's settings, scroll to **Privileged Gateway Intents** and enable **Message Content Intent**.
>
> **3. Invite the bot to your server**
>
> Go to **OAuth2 > URL Generator**. Select the `bot` scope and enable these permissions:
>
> * View Channels
> * Send Messages
> * Send Messages in Threads
> * Create Public Threads
> * Read Message History
> * Attach Files
> * Add Reactions
>
> Open the generated URL to add the bot to your server.
>
> **4. Install the plugin**
>
> To install the Discord plugin, run `claude` in your terminal, then paste this command at the Claude Code prompt:
>
> ```
> /plugin install discord@claude-plugins-official
> ```
>
> In the panel that opens, select **Install for you (user scope)** to have the plugin in all your projects. The install is done when you see `Plugin is now active.`
>
> To fix an install error, search for its message in [Troubleshoot plugins](/docs/en/plugins/troubleshooting).
>
> **5. Configure your token**
>
> Run the configure command with the bot token you copied:
>
> ```
> /discord:configure <token>
> ```
>
> This saves it to `~/.claude/channels/discord/.env`. You can also set `DISCORD_BOT_TOKEN` in your shell environment before launching Claude Code.
>
> **6. Restart with channels enabled**
>
> To let messages to your bot reach the session, exit Claude Code and restart with the channel flag:
>
> ```bash theme={null}
> claude --channels plugin:discord@claude-plugins-official
> ```
>
> Then, to start the plugin's [MCP server](/docs/en/mcp#plugin-provided-mcp-servers) with your token, reconnect it at the Claude Code prompt:
>
> ```
> /mcp reconnect plugin:discord:discord
> ```
>
> You see `Reconnected to plugin:discord:discord` when it starts.
>
> **7. Pair your account**
>
> DM your bot on Discord. The bot replies with a pairing code.
>
> > [!NOTE]
> >
> > If your bot doesn't respond, make sure Claude Code is running with `--channels` from the previous step.
>
> Back in Claude Code, run:
>
> ```
> /discord:access pair <code>
> ```
>
> Then lock down access so only your account can send direct messages:
>
> ```
> /discord:access policy allowlist
> ```

> [tab] iMessage
>
> View the full [iMessage plugin source](https://github.com/anthropics/claude-plugins-official/tree/main/external_plugins/imessage).
>
> The iMessage channel reads your Messages database directly and sends replies through AppleScript. It requires macOS and needs no bot token or external service.
>
> **1. Grant Full Disk Access**
>
> The Messages database at `~/Library/Messages/chat.db` is protected by macOS. The first time the server reads it, macOS prompts for access: click **Allow**. The prompt names whichever app launched Bun, such as Terminal, iTerm, or your IDE.
>
> If the prompt doesn't appear or you clicked Don't Allow, grant access manually under **System Settings > Privacy & Security > Full Disk Access** and add your terminal. Without this, the server exits immediately with `authorization denied`.
>
> **2. Install the plugin**
>
> To install the iMessage plugin, run `claude` in your terminal, then paste this command at the Claude Code prompt:
>
> ```
> /plugin install imessage@claude-plugins-official
> ```
>
> In the panel that opens, select **Install for you (user scope)** to have the plugin in all your projects. The install is done when you see `Plugin is now active.`
>
> To fix an install error, search for its message in [Troubleshoot plugins](/docs/en/plugins/troubleshooting).
>
> **3. Restart with channels enabled**
>
> Exit Claude Code and restart with the channel flag:
>
> ```bash theme={null}
> claude --channels plugin:imessage@claude-plugins-official
> ```
>
> Then, to start the plugin's [MCP server](/docs/en/mcp#plugin-provided-mcp-servers) with Full Disk Access, reconnect it at the Claude Code prompt:
>
> ```
> /mcp reconnect plugin:imessage:imessage
> ```
>
> You see `Reconnected to plugin:imessage:imessage` when it starts.
>
> **4. Text yourself**
>
> Open Messages on any device signed into your Apple ID and send a message to yourself. It reaches Claude immediately: self-chat bypasses access control with no setup.
>
> > [!NOTE]
> >
> > The first reply Claude sends triggers a macOS Automation prompt asking if your terminal can control Messages. Click **OK**.
>
> **5. Allow other senders**
>
> By default, only your own messages pass through. To let another contact reach Claude, add their handle:
>
> ```
> /imessage:access allow +15551234567
> ```
>
> Handles are phone numbers in `+country` format or Apple ID emails like `user@example.com`.

## Quickstart

Fakechat is an officially supported demo channel that runs a chat UI on localhost, with nothing to authenticate and no external service to configure.

Once you install and enable fakechat, you can type in the browser and the message arrives in your Claude Code session. Claude replies, and the reply shows up back in the browser. After you've tested the fakechat interface, try out [Telegram](https://github.com/anthropics/claude-plugins-official/tree/main/external_plugins/telegram), [Discord](https://github.com/anthropics/claude-plugins-official/tree/main/external_plugins/discord), or [iMessage](https://github.com/anthropics/claude-plugins-official/tree/main/external_plugins/imessage).

To try the fakechat demo, you'll need:

* Claude Code [installed and authenticated](/docs/en/quickstart#step-1-install-claude-code) with a claude.ai account or a Claude Console API key
* [Bun](https://bun.sh) installed. The pre-built channel plugins are Bun scripts. Check with `bun --version`; if that fails, [install Bun](https://bun.sh/docs/installation).
* **Team, Enterprise, or managed Console org**: your admin must [enable channels](#enterprise-controls) in managed settings

**1. Install the fakechat channel plugin**

To install the fakechat plugin, run `claude` in your terminal, then paste this command at the Claude Code prompt:

```text theme={null}
/plugin install fakechat@claude-plugins-official
```

In the panel that opens, select **Install for you (user scope)** to have the plugin in all your projects. The install is done when you see `Plugin is now active.`

To fix an install error, search for its message in [Troubleshoot plugins](/docs/en/plugins/troubleshooting).

**2. Restart with the channel enabled**

Exit Claude Code, then restart with `--channels` and pass the fakechat plugin you installed:

```bash theme={null}
claude --channels plugin:fakechat@claude-plugins-official
```

The fakechat server starts automatically. The startup screen shows a channels notice stating that messages from `plugin:fakechat@claude-plugins-official` inject directly in this session. If the plugin isn't installed or isn't on the approved allowlist, a warning line naming the problem appears below that notice.

> [!TIP]
>
> You can pass several plugins to `--channels`, space-separated.

**3. Push a message in**

Open the fakechat UI at [http://localhost:8787](http://localhost:8787) and type a message:

```text theme={null}
what's in my working directory?
```

The message arrives in your Claude Code session. The terminal shows it as an inbound channel line like `← fakechat · web: what's in my working directory?`, while the model receives it as a `<channel source="plugin:fakechat:fakechat">` event, using the plugin's scoped server name. Claude reads it, does the work, and calls fakechat's `reply` tool. If Claude Code asks for permission for the first reply, approve it. The answer shows up in the chat UI.

If Claude hits a permission prompt while you're away from the terminal, the session pauses for your answer. Channel servers that declare the [permission relay capability](/docs/en/channels-reference#relay-permission-prompts) can forward these prompts to you so you can approve or deny remotely. For unattended use, [`--dangerously-skip-permissions`](/docs/en/permission-modes#skip-all-checks-with-bypasspermissions-mode) bypasses most prompts, but only use it in environments you trust. The [actions no mode auto-approves](/docs/en/permission-modes#actions-no-mode-auto-approves) still apply.

When you run channels in non-interactive mode with `-p`, tools that need terminal input, such as multiple-choice questions and plan mode approval, are disabled so the session never stalls waiting for input.

## Security

The Telegram, Discord, and iMessage channel plugins check direct messages against a sender allowlist. Other people's direct messages reach your session only after you add those people to the list.

Telegram and Discord bootstrap the list by pairing:

1. Find your bot in Telegram or Discord and send it any message
2. The bot replies with a pairing code
3. In your Claude Code session, run `/telegram:access pair <code>` or `/discord:access pair <code>`
4. Your sender ID is added to the allowlist

iMessage works differently: texting yourself bypasses the gate automatically, and you add other contacts by handle with `/imessage:access allow`.

You control which servers are enabled each session with `--channels`. Your organization controls availability with [`channelsEnabled`](#enterprise-controls) on claude.ai Team and Enterprise plans and on Console organizations that deploy managed settings. Being in `.mcp.json` isn't enough to push channel messages.

The allowlist also gates [permission relay](/docs/en/channels-reference#relay-permission-prompts) if the channel declares it. Anyone who can reply through the channel can approve or deny tool use in your session, so only allowlist senders you trust with that authority.

## Enterprise controls

Admins control availability through two [managed settings](/docs/en/settings) that users cannot override. The default depends on how you authenticate:

* **claude.ai Team and Enterprise**: channels are blocked until an Owner [enables them](#enable-channels-for-your-organization).
* **Anthropic Console with API key authentication**: channels are permitted by default. You only need this setting if your organization deploys managed settings.

In all cases, no channel runs until a user opts it in for the session with `--channels`.

| Setting | Purpose | When not configured |
| :- | :- | :- |
| `channelsEnabled` | Master switch. Must be `true` for any channel to deliver messages. Blocks all channels including the development flag when off. See [Enable channels for your organization](#enable-channels-for-your-organization). | claude.ai Team and Enterprise: channels blocked. Console: channels allowed unless your organization deploys managed settings, in which case channels are blocked until this key is set |
| `allowedChannelPlugins` | Which plugins can register once channels are enabled. Replaces the Anthropic-maintained list when set. | Anthropic default list applies |

On Pro, Max, and Ultra plans, channels are available without `channelsEnabled`, and users opt in per session with `--channels`.

### Enable channels for your organization

Enable channels for your organization from [**Organization settings > Claude Code > Channels**](https://claude.ai/admin-settings/claude-code), which requires the Owner role, or by setting `channelsEnabled` to `true` in managed settings.

Once enabled, users in your organization can use `--channels` to opt channel servers into individual sessions. If the setting is disabled or unset, the MCP server still connects and its tools work, but channel messages won't arrive. A startup warning tells the user to have an admin enable the setting.

### Restrict which channel plugins can run

By default, any plugin on the Anthropic-maintained allowlist can register as a channel. Team, Enterprise, and Console admins can replace that allowlist with their own by setting `allowedChannelPlugins` in managed settings. Use this to restrict which official plugins are allowed, approve channels from your own internal marketplace, or both.

Each entry names a plugin and the marketplace it comes from:

```json theme={null}
{
  "channelsEnabled": true,
  "allowedChannelPlugins": [
    { "marketplace": "claude-plugins-official", "plugin": "telegram" },
    { "marketplace": "claude-plugins-official", "plugin": "discord" },
    { "marketplace": "acme-corp-plugins", "plugin": "internal-alerts" }
  ]
}
```

If you set an empty array, you block all channel plugins from the allowlist, but `--dangerously-load-development-channels` can still bypass that block for local testing. To block the development flag too for Team, Enterprise, and Console sign-ins, leave `channelsEnabled` unset instead.

The `allowedChannelPlugins` setting requires `channelsEnabled: true`. If a user passes a plugin to `--channels` that isn't on your list, Claude Code starts normally but the channel doesn't register. A channel on your list also fails to register if its server [negotiates MCP protocol revision 2026-07-28](/docs/en/mcp#push-messages-with-channels).

## Research preview

Channels are a research preview feature. The `--channels` flag syntax and protocol contract may change based on feedback.

Neither `--channels` nor `--dangerously-load-development-channels` appears in `claude --help` while the feature is in preview. The flags work even though they aren't listed.

During the preview, `--channels` only accepts plugins from an Anthropic-maintained allowlist, or from your organization's allowlist if an admin has set [`allowedChannelPlugins`](#restrict-which-channel-plugins-can-run). The channel plugins in [claude-plugins-official](https://github.com/anthropics/claude-plugins-official/tree/main/external_plugins) are the default approved set. If you pass something that isn't on the effective allowlist, Claude Code starts normally but the channel doesn't register, and the startup notice tells you why.

To test a channel you're building, pass it to `--dangerously-load-development-channels` in the `plugin:<name>@<marketplace>` or `server:<name>` form. See [Test during the research preview](/docs/en/channels-reference#test-during-the-research-preview) for information about testing custom channels that you build.

Report issues or feedback on the [Claude Code GitHub repository](https://github.com/anthropics/claude-code/issues).

## How channels compare

Several Claude Code features connect to systems outside the terminal, each suited to a different kind of work:

| Feature | What it does | Good for |
| - | - | - |
| [Cloud sessions](/docs/en/claude-code-on-the-web) | Run tasks in a fresh cloud sandbox, cloned from GitHub | Delegating self-contained async work you check on later |
| [Claude Tag](https://claude.com/docs/claude-tag/overview) | Spawns a cloud session from an `@Claude` mention in a channel or thread | Starting tasks directly from a team conversation |
| Standard [MCP server](/docs/en/mcp) | Claude queries it during a task or [subscribes to its events](/docs/en/mcp#mcp-events) | Giving Claude on-demand access to read or query a system |
| [Remote Control](/docs/en/remote-control) | You drive your local session from claude.ai or the Claude mobile app | Steering an in-progress session while away from your desk |

Channels push messages from non-Claude sources into your already-running local session.

* **Chat bridge**: ask Claude something from your phone via Telegram, Discord, or iMessage, and the answer comes back in the same chat while the work runs on your machine against your real files.
* **[Webhook receiver](/docs/en/channels-reference#example-build-a-webhook-receiver)**: a webhook from CI, your error tracker, a deploy pipeline, or other external service arrives where Claude already has your files open and remembers what you were debugging.

## Next steps

Once you have a channel running, explore these related features:

* [Build your own channel](/docs/en/channels-reference) for systems that don't have plugins yet
* [Remote Control](/docs/en/remote-control) to drive a local session from your phone instead of forwarding events into it
* [Session-scoped scheduled tasks](/docs/en/scheduled-tasks) to poll on a timer instead of reacting to pushed events