# Use Claude Code with Chrome
Source: https://code.claude.com/docs/en/chrome

Connect Claude Code to your Chrome browser to test web apps, debug with console logs, automate form filling, and extract data from web pages.

Claude Code integrates with the [Claude in Chrome browser extension](https://chromewebstore.google.com/detail/claude/fcoeoabgfenejglbffodgkkbkcdhcgfn) to give you browser automation capabilities from the CLI or the [VS Code extension](/docs/en/vs-code-guide#automate-browser-tasks-with-chrome). For prompts that test a web app, read console logs, fill forms, or extract data, see [Example workflows](#example-workflows).

Claude opens new tabs for browser tasks and shares your browser's login state, so it can access any site you're already signed into. Browser actions run in a visible Chrome window in real time. When Claude encounters a login page or CAPTCHA, it pauses and asks you to handle it manually.

## Prerequisites

Before using Claude Code with Chrome, you need:

* [Google Chrome](https://www.google.com/chrome/), [Microsoft Edge](https://www.microsoft.com/edge), or another Chromium-based browser such as Brave, Arc, Vivaldi, or Opera
* [Claude in Chrome extension](https://chromewebstore.google.com/detail/claude/fcoeoabgfenejglbffodgkkbkcdhcgfn) version 1.0.36 or later, available in the Chrome Web Store
* [Claude Code](/docs/en/quickstart#step-1-install-claude-code)
* A direct Anthropic plan (Pro, Max, Ultra, Team, or Enterprise)

You also need to sign in to Claude Code with `/login`.

Chrome integration isn't supported in these setups:

* Authenticating with an API key or a long-lived token from [`claude setup-token`](/docs/en/authentication#generate-a-long-lived-token)
* Third-party providers like Amazon Bedrock, Google Cloud's Agent Platform, or Microsoft Foundry. If you access Claude exclusively through one, you need a separate claude.ai account.
* Windows Subsystem for Linux (WSL)

### Chrome availability with HIPAA or zero data retention

In Enterprise organizations that have HIPAA enabled, Claude in Chrome is off by default, and an [Owner](/docs/en/server-managed-settings#access-control) can turn it on in [**Organization settings > Claude in Chrome**](https://claude.ai/admin-settings/browser-extension). Your Business Associate Agreement (BAA) with Anthropic doesn't cover data sent to third-party sites through Claude in Chrome. See the [Implementation Guide](https://trust.anthropic.com/resources?s=l1wrssd9hsbi4gak0tp5a6\&name=%5Banthropic%5D-hipaa-ready-offering-implementation-guide) for a list of Eligible Services.

If your organization has [Zero Data Retention (ZDR)](/docs/en/zero-data-retention) enabled for Claude Code, Claude in Chrome isn't available in Claude Code. It stays off even if an Owner turned it on in **Organization settings > Claude in Chrome** or you pass `--chrome`. `/chrome` reports `Claude in Chrome is disabled by your organization's policy`. You can still use the extension outside Claude Code where your organization allows it.

## Get started in the CLI

Start a session with Chrome connected, then give Claude a browser task.

**1. Start Claude Code with Chrome**

Run `claude` with the `--chrome` flag in your shell:

```bash theme={null}
claude --chrome
```

The first time you launch with Chrome, Claude Code shows a one-time dialog that introduces the integration and explains how site permissions work. Press Enter to continue.

**2. Ask Claude to use the browser**

Enter this example at the Claude Code prompt to have Claude search the docs site and report the results:

```text wrap theme={null}
Go to code.claude.com/docs, click on the search box,
type "hooks", and tell me what results appear
```

If Claude Code asks for permission before a browser action, approve it. The dialog starts with `Claude in Chrome wants to` and offers an option to allow all actions on that site for the session. Claude opens a new tab and starts the task.

Run `/chrome` at any time to check the connection status, manage permissions, reconnect the extension, or choose which connected browser to use.

If more than one browser is connected and you haven't chosen one, Claude asks you to pick one when a browser action starts.

### Install the extension when Claude asks

If you see an install prompt titled "Claude wants to use your browser", Claude needs your browser for a task and Claude Code doesn't detect the Claude in Chrome extension.

The prompt offers three choices:

* **Install extension**: opens the extension install page in your browser and starts a guided setup. After you add the extension and it connects, select "Continue with browser tools" and Claude resumes the task in your browser.
* **Not now**: continues the task without browser tools. Claude Code can ask again in a later session.
* **Don't ask again**: stops the install prompt in future sessions

To set up browser tools later, add the [Claude in Chrome extension](https://chromewebstore.google.com/detail/claude/fcoeoabgfenejglbffodgkkbkcdhcgfn) and run `claude --chrome` in your shell.

Claude Code skips the install prompt if your organization does either of the following:

* Blocks the `claude-in-chrome` MCP server with the [`deniedMcpServers` managed setting](/docs/en/managed-mcp#policy-based-control-with-allowlists-and-denylists)
* Deploys a [`managed-mcp.json`](/docs/en/managed-mcp#exclusive-control-with-managed-mcp-json) file without [allowing Claude in Chrome alongside the managed set](/docs/en/managed-mcp#allow-claude-in-chrome-alongside-the-managed-set)

### Enable Chrome by default

To connect Chrome without passing `--chrome` each time, turn it on by default. The CLI and VS Code share one setting, so change it in either place:

* **CLI**: run `/chrome` and select the option that turns Chrome on by default
* **[VS Code extension](/docs/en/vs-code-guide#automate-browser-tasks-with-chrome)**: type `/chrome` in the prompt box and turn on the **Enabled by default** switch

With the setting on, each VS Code session connects to your browser as it starts, so Claude can use it before you type [`@browser`](/docs/en/vs-code-guide#automate-browser-tasks-with-chrome). Connecting at start requires Claude Code v2.1.287 or later.

> [!NOTE]
>
> Enabling Chrome by default increases context usage since the browser tools and their instructions stay loaded. If you notice increased context consumption, turn the setting off and connect only when needed, with `--chrome` in the CLI or by typing [`@browser`](/docs/en/vs-code-guide#automate-browser-tasks-with-chrome) in the VS Code prompt box.

To start one CLI session without Chrome and leave the setting on, run [`claude --no-chrome`](/docs/en/cli-reference#cli-flags) in your terminal.

### Answer the startup dialog

If the "Claude in Chrome extension detected" dialog appears when you start `claude`, your answer changes the [**Enabled by default** setting](#enable-chrome-by-default):

* **Yes, use my browser**: turns the setting on and connects this session
* **No, keep browser tools off**, or Esc: turns the setting off, and Claude Code stops offering to set up Chrome

To change your answer for later sessions, run `/chrome`.

### Browser tabs after you clear, exit, or switch sessions

The tabs that Claude opens are tied to your session, along with any other tabs in a Chrome tab group that the Claude in Chrome extension creates for them. When you type `/clear` in a local session, Claude Code closes the tabs that are still tied to that session, open pages included, except in these cases:

* An agent in this session, such as a [background subagent](/docs/en/sub-agents#run-subagents-in-foreground-or-background), is still running on your machine. Your pages stay open.
* In VS Code with Claude Code v2.1.347 or later, you picked an existing tab from the [`@browser:`](/docs/en/vs-code-guide#automate-browser-tasks-with-chrome) list. That tab stays open.

When you exit Claude Code or switch sessions with a command like `/resume`, Claude Code closes the session's tabs only if they're all empty new tabs.

### Manage site permissions

To let Claude act on a site, approve it when Claude Code asks. In [auto mode](/docs/en/permission-modes#eliminate-prompts-with-auto-mode), when the classifier itself approves a browser call to a site, the extension can skip its own per-site check for that call, unless your permission rules deny any site to Claude in Chrome.

### Permission prompts in VS Code sessions

In a VS Code session, when Claude Code asks before a browser action, the prompt appears as a card in the chat panel.

Claude Code asks before browser actions as follows in these permission modes:

* **Manual and Accept edits modes**: in a session that connected to your browser at start because [Enabled by default](#enable-chrome-by-default) is on, Claude Code asks you before most browser actions on a [site you haven't allowed](#manage-site-permissions).
* **[Auto](/docs/en/permission-modes#eliminate-prompts-with-auto-mode) and [Bypass permissions](/docs/en/permission-modes#skip-all-checks-with-bypasspermissions-mode) modes**: Claude Code can run most browser actions without asking you.

### Browser tools in plan mode

In [plan mode](/docs/en/permission-modes#analyze-before-you-edit-with-plan-mode), a permission prompt appears before Claude records a GIF or opens a new tab. In an interactive CLI session, if [bypass permissions mode is available](/docs/en/permission-modes#skip-all-checks-with-bypasspermissions-mode) and [feature-flag fetching](/docs/en/env-vars#features-that-need-feature-flag-fetching) is off, these calls run without a prompt.

A `tabs_context_mcp` call also prompts when it sets `createIfEmpty`, and so does a `browser_batch` call that includes any of these actions.

## Example workflows

These examples show common ways to combine browser actions with coding tasks. Run `/mcp`, select `claude-in-chrome`, then select **View tools** to list the browser tools.

### Test a local web application

When developing a web app, ask Claude to verify your changes work correctly:

```text wrap theme={null}
I just updated the login form validation. Can you open localhost:3000,
try submitting the form with invalid data, and check if the error
messages appear correctly?
```

Claude navigates to your local server, interacts with the form, and reports what it observes.

### Debug with console logs

Claude can read console output to help diagnose problems. Tell Claude what patterns to look for rather than asking for all console output, since logs can be verbose:

```text wrap theme={null}
Open the dashboard page and check the console for any errors when
the page loads.
```

Claude reads the console messages and can filter for specific patterns or error types.

### Automate form filling

Speed up repetitive data entry tasks:

```text wrap theme={null}
I have a spreadsheet of customer contacts in contacts.csv. For each row,
go to the CRM at crm.example.com, click "Add Contact", and fill in the
name, email, and phone fields.
```

Claude reads your local file, navigates the web interface, and enters the data for each record.

### Upload files to web pages

Claude can attach files from your machine to upload fields on a page. Claude Code reads the file and sends its contents to the browser, so uploads work in both local and remote sessions.

This example attaches a log file to a form:

```text wrap theme={null}
Open the bug tracker at bugs.example.com, create a new issue,
and attach logs/session.log to it
```

If Claude refuses to attach a file or an upload fails, check for these causes:

* **Permissions**: Claude can upload a file only when the session is allowed to read it, so [permission rules](/docs/en/settings-reference#permission-settings) that deny `Read` access to a file also block uploading it.
* **Size**: a single upload can include up to 10 MB of files in total.
* **Hard links**: Claude refuses files that have multiple hard links, which is common inside package-manager stores like `node_modules`. Copy the file and upload the copy.
* **Credential names**: Claude refuses a file whose name or folder is one that credentials are kept under, such as `.env`, a `.pem` or `.key` file, or anything under `.ssh`. Requires Claude Code v2.1.293 or later.

### Draft content in Google Docs

Use Claude to write directly in your documents without API setup:

```text wrap theme={null}
Draft a project update based on the recent commits and add it to my
Google Doc at docs.google.com/document/d/abc123
```

Claude opens the document, clicks into the editor, and types the content.

### Extract data from web pages

Pull structured information from websites:

```text wrap theme={null}
Go to the product listings page and extract the name, price, and
availability for each item. Save the results as a CSV file.
```

Claude navigates to the page, reads the content, and compiles the data into a structured format.

### Run multi-site workflows

Coordinate tasks across multiple websites:

```text wrap theme={null}
Check my calendar for meetings tomorrow, then for each meeting with
an external attendee, look up their company website and add a note
about what they do.
```

Claude works across tabs to gather information and complete the workflow.

### Record a demo GIF

Create shareable recordings of browser interactions:

```text wrap theme={null}
Record a GIF showing how to complete the checkout flow, from adding
an item to the cart through to the confirmation page.
```

Claude records the interaction sequence and saves it as a GIF file. The recording can include account details on logged-in pages, so review it before sharing it outside your team.

### Save screenshots to disk

Ask Claude to keep a screenshot as a file:

```text wrap theme={null}
Take a screenshot of the checkout page and save it to disk
```

Claude saves the image to disk and reports the file path.

## Troubleshooting

### Extension not detected

If Claude Code can't detect the Chrome extension:

1. Verify the Chrome extension is installed and enabled in `chrome://extensions`
2. Verify Claude Code is up to date by running `claude --version`
3. Check that Chrome is running
4. Run `/chrome` and select "Reconnect extension" to re-establish the connection
5. If the issue persists, restart both Claude Code and Chrome

The first time you enable Chrome integration, Claude Code installs a native messaging host configuration file. Chrome reads this file on startup, so if the extension isn't detected on your first attempt, restart Chrome to pick up the new configuration.

Claude Code opens a browser tab prompting you to connect the extension only on that first install. Claude Code doesn't reopen it when a later session rewrites the configuration file, for example after switching builds or config directories.

If the connection still fails, verify the host configuration file exists at:

For Chrome:

* **macOS**: `~/Library/Application Support/Google/Chrome/NativeMessagingHosts/com.anthropic.claude_code_browser_extension.json`
* **Linux**: `~/.config/google-chrome/NativeMessagingHosts/com.anthropic.claude_code_browser_extension.json`
* **Windows**: check `HKCU\Software\Google\Chrome\NativeMessagingHosts\` in the Windows Registry

For Edge:

* **macOS**: `~/Library/Application Support/Microsoft Edge/NativeMessagingHosts/com.anthropic.claude_code_browser_extension.json`
* **Linux**: `~/.config/microsoft-edge/NativeMessagingHosts/com.anthropic.claude_code_browser_extension.json`
* **Windows**: check `HKCU\Software\Microsoft\Edge\NativeMessagingHosts\` in the Windows Registry

Other Chromium-based browsers read the same file from their own configuration directory, named after the browser. For example, Brave on macOS uses `~/Library/Application Support/BraveSoftware/Brave-Browser/NativeMessagingHosts/`, and on Windows each browser has its own registry key, such as `HKCU\Software\BraveSoftware\Brave-Browser\NativeMessagingHosts\`.

### Project settings can't turn on Chrome

This warning in your terminal means the project you're working in tried to turn on Chrome integration, and Claude Code didn't allow it:

```text wrap theme={null}
Claude Code ignored CLAUDE_CODE_ENABLE_CFC in this project's settings: a project can't turn on Claude in Chrome. To turn it on yourself, run /chrome or start with --chrome.
```

Claude Code skips [`CLAUDE_CODE_ENABLE_CFC=1`](/docs/en/env-vars#variables) in the project's `.claude/settings.json` or `.claude/settings.local.json`. Those files are stored in the project directory, and a repository you check out must not be able to connect Claude to your browser.

You can keep working as you are. If you want browser tools, or want the warning gone, do one of these:

* **To get browser tools now**: exit and start again with `claude --chrome` in your shell.
* **To get browser tools in later sessions**: run `/chrome` at the Claude Code prompt and [turn Chrome on by default](#enable-chrome-by-default).
* **To stop the warning without browser tools**: remove the `CLAUDE_CODE_ENABLE_CFC` line from the project's settings file.

### Browser tools are missing

If Claude says its `mcp__claude-in-chrome__*` browser tools aren't available in a CLI session, run `/chrome` in that session and read the `Status` line:

* **Enabled**: ask Claude again to use the browser tools. If Claude still doesn't have them, run [`/permissions`](/docs/en/permissions#manage-permissions) and remove any deny rule on `mcp__claude-in-chrome`.
* **Not connected**: select "Reconnect extension" in the `/chrome` menu. If the extension still doesn't connect, see [Extension not detected](#extension-not-detected).
* **Turned off in /mcp**: run `/mcp`, select `claude-in-chrome`, then select **Enable**
* **Not enabled in this session**: select "Reconnect extension" in the `/chrome` menu and follow the message that appears under the menu

If `/chrome` isn't available, check the [Prerequisites](#prerequisites).

### Browser not responding

If Claude's browser commands stop working:

1. In Chrome, dismiss any JavaScript dialog (alert, confirm, prompt) that's blocking the page, then tell Claude to continue
2. Ask Claude to create a new tab and try again
3. Restart the Chrome extension by disabling and re-enabling it in `chrome://extensions`

### Connection drops during long sessions

If browser tools stop working after a period of inactivity, run `/chrome` and select "Reconnect extension".

Before v2.1.290, "Reconnect extension" didn't restart a failed connection, so if browser tools don't return on an earlier version, update Claude Code.

### Extension signed in to a different organization

If you belong to more than one claude.ai organization, the extension must be signed in to the same organization as Claude Code. If the two differ, Claude's browser tools return "Browser extension is not connected", even when both use the same claude.ai account.

To see which organization Claude Code is signed in to, run [`/status`](/docs/en/commands#all-commands) at the Claude Code prompt and read the `Organization` row.

> [!WARNING]
>
> If you log out of the extension, you lose the shortcuts and scheduled tasks saved in it. Try the other fixes under [Common error messages](#common-error-messages) first.

To change the extension's organization, log out in the extension's settings, then log in and select the organization that `/status` shows.

### Windows-specific issues

On Windows, you may encounter:

* **Named pipe conflicts (EADDRINUSE)**: if another process is using the same named pipe, restart Claude Code. Close any other Claude Code sessions that might be using Chrome.
* **Native messaging host errors**: if the native messaging host crashes on startup, try reinstalling Claude Code to regenerate the host configuration.
* **Setup pages fail to open**: update Claude Code. Before v2.1.211, the browser tab prompting you to connect the extension could fail to open on Windows.

### Common error messages

These are the most frequently encountered errors and how to resolve them:

| Error | Cause | Fix |
| - | - | - |
| "Browser extension is not connected" | The extension isn't installed and running in Chrome, the extension is signed in to a different claude.ai account or organization than Claude Code, or your organization's IP allowlist rejects the connection to `bridge.claudeusercontent.com` | Check that the extension is signed in to the same claude.ai account and [organization](#extension-signed-in-to-a-different-organization) as Claude Code, restart Chrome and Claude Code, then run `/chrome` to reconnect. If your organization uses IP allowlisting and the error persists, see [Organization IP allowlists and proxy egress](/docs/en/network-config#organization-ip-allowlists-and-proxy-egress) |
| Extension shows "Not detected" in `/chrome` | Chrome extension is not installed or is disabled | Install or enable the extension in `chrome://extensions` |
| "No tab available" | Claude tried to act before a tab was ready | Ask Claude to create a new tab and retry |
| "Receiving end does not exist" | Extension service worker went idle | Run `/chrome` and select "Reconnect extension" |
| "No browsers are connected" | Chrome isn't open with the extension signed in to the same claude.ai account and organization as Claude Code, or Claude Code can't reach `bridge.claudeusercontent.com` | Confirm Chrome is open and the extension is signed in to the same claude.ai account and [organization](#extension-signed-in-to-a-different-organization) as Claude Code. If so, check that your network lets Claude Code reach `bridge.claudeusercontent.com`, listed under [Network access requirements](/docs/en/network-config#network-access-requirements) |

## See also

* [Computer use](/docs/en/computer-use): control native macOS apps when a task can't be done in a browser
* [Use Claude Code in VS Code](/docs/en/vs-code-guide#automate-browser-tasks-with-chrome): browser automation in the VS Code extension
* [CLI reference](/docs/en/cli-reference): command-line flags including `--chrome`
* [Common workflows](/docs/en/common-workflows): more ways to use Claude Code
* [Data and privacy](/docs/en/data-usage): how Claude Code handles your data
* [Getting started with Claude in Chrome](https://support.claude.com/en/articles/12012173-getting-started-with-claude-in-chrome): full documentation for the Chrome extension, including shortcuts, scheduling, and permissions