# Use Claude Code in the cloud
Source: https://code.claude.com/docs/en/claude-code-on-the-web

Run Claude Code sessions in the cloud from your browser, phone, Desktop app, or terminal, move them with `--cloud` and `--teleport`, and auto-fix pull requests.

> [!NOTE]
>
> Cloud sessions are available on Pro, Max, Ultra, and Team plans, and for Enterprise users with [a seat that includes Claude Code](https://support.claude.com/en/articles/11845131-use-claude-code-with-your-team-or-enterprise-plan). If [custom roles](https://support.claude.com/en/articles/13930452) govern your access, you also need a role with the cloud sessions permission to start sessions on Anthropic's infrastructure from the browser, apps, or terminal. Ask an Owner to add it to one of your roles at [**Organization settings > Roles**](https://claude.ai/admin-settings/roles).

A cloud session is a Claude Code session that runs on cloud infrastructure. By default it runs on infrastructure Anthropic manages, or on your organization's [self-hosted environment](/docs/en/self-hosted-environments) when routed there.

The session keeps running after you close your laptop, and you can check on it or steer it from any device. It counts toward your plan's usage limits alongside the rest of your Claude and Claude Code usage, and there's no separate charge for the cloud VM.

To let cloud sessions clone your code from GitHub and push branches, connect GitHub with one of the [GitHub connection methods](#github-authentication-options). If your repository is on GitLab, Bitbucket, or another host, see [Platform restrictions](#limitations) for what works.

You can start a cloud session from any of these surfaces:

* **Browser**: [claude.ai/code](https://claude.ai/code), also called Claude Code on the web
* **Mobile**: the **Code** tab in the [Claude app](/docs/en/mobile)
* **Desktop app**: select an environment under **Cloud** in the environment selector when you [start a session](/docs/en/desktop#run-long-running-tasks-in-the-cloud)
* **Terminal**: [`claude --cloud`](#from-terminal-to-cloud)
* **Cloud scheduled tasks**: [scheduled and triggered runs](/docs/en/routines) each run as a cloud session

Once you're set up, use this page to move work between your terminal and the cloud, manage and share sessions, turn on auto-fix for pull requests, and troubleshoot.

> [!NOTE]
>
> These cases are covered on other pages:
>
> * **Starting your first cloud session**: [Get started with cloud sessions](/docs/en/web-quickstart) connects GitHub and walks through a task in the browser
> * **Many cloud sessions for one body of work**: a [project](/docs/en/claude-projects) has Claude start and keep track of them for you
> * **Steering a local session from another device**: sessions in your terminal, IDE, or the Desktop app with **Local** selected run on your machine, and [Remote Control](/docs/en/remote-control) lets you reach them from your phone or browser

## Cloud environments

Every cloud session runs in a [cloud environment](/docs/en/cloud-environments), the saved configuration that controls network access, environment variables, and setup scripts.

* **Your first environment**: if you don't have one yet, onboarding can set up a **Default** environment with [**Limited** network access](/docs/en/cloud-environments#access-levels). See [The Default environment](/docs/en/cloud-environments#the-default-environment) for when it does
* **Which environment a session uses**: see [The Default environment](/docs/en/cloud-environments#the-default-environment) for how sessions choose an environment when you have more than one
* **Change what sessions can reach or run at startup**: see [Configure cloud environments](/docs/en/cloud-environments)
* **What's installed without any configuration**: see [Installed tools](/docs/en/cloud-environments#installed-tools)

## GitHub authentication options

Cloud sessions need access to your GitHub repositories to clone code and push branches. You can grant access in two ways:

| Method | How you connect | Repositories sessions can reach | Best for |
| :- | :- | :- | :- |
| **GitHub App** | Authorize the Claude GitHub App during [web onboarding](/docs/en/web-quickstart) | Any public repository, and private repositories that the Claude GitHub App is installed on | Browser onboarding; teams that want [Auto-fix](#auto-fix-pull-requests) |
| **`/web-setup`** | Run `/web-setup` in your terminal to send your local `gh` CLI token to your Claude account | Any repository your `gh` token can access, whether or not the Claude GitHub App is installed | Individual developers who already use `gh` |

These features depend on the Claude GitHub App being installed on the repository:

* **Auto-fix**: installing the Claude GitHub App on a repository also enables [Auto-fix](#auto-fix-pull-requests) for pull requests in it
* **Projects**: threads in a [project](/docs/en/claude-projects) need the Claude GitHub App installed on each repository they clone, whichever method you connected with. See [Set up GitHub access](/docs/en/claude-projects#set-up-github-access)

In Anthropic-hosted environments, your GitHub credentials stay encrypted on Anthropic's servers and never enter a session's VM. GitHub operations from the VM go through the [GitHub proxy](/docs/en/cloud-environments#github-proxy), which attaches the credential on the server side.

See [Connect from your terminal](/docs/en/web-quickstart#connect-from-your-terminal) for the `/web-setup` walkthrough, including what `/web-setup` stores and how to remove it.

> [!NOTE]
>
> Organizations with [Zero Data Retention](/docs/en/zero-data-retention) enabled can't use `/web-setup` or other cloud session features. Organizations that use [customer-managed encryption keys](https://platform.claude.com/docs/en/manage-claude/cmek) (CMEK) can't start cloud sessions either.
>
> If your organization has the [HIPAA configuration](/docs/en/hipaa-setup) applied, you can't use `/web-setup`. An Owner can turn on cloud sessions once the [unified HIPAA configuration](/docs/en/hipaa-setup#cloud-sessions-and-remote-control-under-the-hipaa-configuration) is applied, so ask an Owner whether it's applied and cloud sessions are on.

### Quick setup for Team and Enterprise

Quick setup is an organization setting that removes steps from members' GitHub and environment setup. On Team and Enterprise plans it's off by default.

Here's what changes for members when it's on:

* **`/web-setup`**: members can connect GitHub with `/web-setup`. While the setting is off, the command is hidden
* **GitHub App prompt**: browser onboarding skips the Claude GitHub App install prompt
* **First environment**: browser onboarding creates the [**Default** environment](/docs/en/cloud-environments#the-default-environment) for members instead of showing the environment form

An [Owner](/docs/en/server-managed-settings#access-control) turns it on with the **Quick setup** toggle at [**Organization settings > Claude Code**](https://claude.ai/admin-settings/claude-code).

## Move tasks between terminal and cloud

These workflows require the [Claude Code CLI](/docs/en/quickstart) signed in to the same claude.ai account. You can start new cloud sessions from your terminal, or pull cloud sessions into your terminal to continue locally. Cloud sessions persist even if you close your laptop, and you can monitor them from anywhere including the Claude mobile app.

> [!NOTE]
>
> From the CLI, session handoff is one-way: you can pull cloud sessions into your terminal with `--teleport`, but you can't push an existing terminal session to the cloud. The `--cloud` flag with a task description creates a new cloud session for your current repository. With `-p` and a session ID or claude.ai/code URL it instead [queues a message into that existing session](/docs/en/claude-code-on-the-web#send-follow-ups-from-the-cli).
>
> To send a local session from the Code tab of the [Desktop app](/docs/en/desktop#continue-in-another-surface) to the cloud, select **Continue in cloud** in the session menu.

### Start a cloud session from your terminal

Start a cloud session from the command line with the `--cloud` flag:

```bash theme={null}
claude --cloud "Fix the authentication bug in src/auth/login.ts"
```

This creates a new cloud session on claude.ai. The cloud VM clones your current directory's GitHub remote at your current branch, so push first if you have local commits. See [Send local repositories without GitHub](#send-local-repositories-without-github) for cases where Claude Code uploads your local repository. If the terminal prints `Branch <name> is not on GitHub`, see [Branch is not on GitHub](#branch-is-not-on-github).

`--cloud` works with a single repository at a time. The task runs in the cloud while you continue working locally.

Open the session on claude.ai or the Claude mobile app to check progress or interact directly.

If Claude asks a question and the session sits idle, you can still answer when you come back, up to [environment expiry](#environment-expired), and the session continues from your answer.

#### Tips for cloud tasks

**Plan locally, execute in the cloud**: for complex tasks, start Claude in plan mode to collaborate on the approach, then send work to the cloud:

```bash theme={null}
claude --permission-mode plan
```

In plan mode, Claude reads files, runs commands to explore, and proposes a plan before starting the work. Once you're satisfied, save the plan to the repo, commit, and push so the cloud VM can clone it.

Then start a cloud session for autonomous execution:

```bash theme={null}
claude --cloud "Execute the migration plan in docs/migration-plan.md"
```

**Run tasks in parallel**: each `--cloud` command creates its own cloud session that runs independently:

```bash theme={null}
claude --cloud "Fix the flaky test in auth.spec.ts"
claude --cloud "Update the API documentation"
claude --cloud "Refactor the logger to use structured output"
```

When a session completes, you can create a PR from claude.ai/code or [teleport](#from-cloud-to-terminal) the session to your terminal to continue working.

#### Send local repositories without GitHub

When you run `claude --cloud` with [feature-flag fetching](/docs/en/env-vars#features-that-need-feature-flag-fetching) on, Claude Code can bundle your local repository and upload it for the cloud session. For example, it uploads a repository that has no git remote, or a github.com repository without the Claude GitHub App, even if you connected GitHub with `/web-setup`.

> [!NOTE]
>
> With the [HIPAA configuration](/docs/en/hipaa-setup) applied, Claude Code refuses to upload a local repository.

For a full clone, the bundle includes your repository history across all branches, plus uncommitted changes to tracked files.

What happens to uncommitted changes in sensitive files depends on your platform:

* **macOS, Linux, and WSL**: the upload excludes uncommitted changes to some credential and key files, such as `.env`, `*.tfvars`, `id_rsa`, and `*.pem` files. It also excludes uncommitted changes to files that a git filter such as Git LFS manages. A `Left on this machine:` notice names the excluded files, and the session starts with the committed version of each, or without the file if none is committed.
* **Native Windows**: uncommitted changes to tracked files upload as they are, including credential and key files.

To keep an edit out of the upload, stash that file before you start the cloud session.

To upload a bundle even when Claude Code would otherwise clone from the remote, set `CCR_FORCE_BUNDLE=1`:

```bash theme={null}
CCR_FORCE_BUNDLE=1 claude --cloud "Run the test suite and fix any failures"
```

Bundled repositories must meet these limits:

* The directory must be a git repository with at least one commit
* The bundled repository must be under 100 MB. Larger repositories fall back to bundling only the current branch, then to a single squashed snapshot of the working tree, and fail if the snapshot is still too large
* Untracked files are not included; run `git add` on files you want the cloud session to see
* On macOS, Linux, and WSL, Claude Code refuses the upload when it can't follow a git setting that affects which attribute rules apply to your files, such as `core.attributesFile` set in an included config file. The [refusal message](/docs/en/errors#the-repository-upload-cant-follow-a-git-setting) names the setting and the fix
* Sessions created from a bundle can push back to a GitHub remote only when your [GitHub connection](#github-authentication-options) has push access to that repository

On macOS, Linux, and WSL, the upload also needs git 2.31 or later and a checkout layout it supports. When a checkout doesn't meet those requirements, Claude Code doesn't start the session. It prints an error that contains `Not uploading this working tree:`, names the cause, and says what to change. These are the common causes:

* **Older git**: the installed git is older than 2.31. Update git, then retry.
* **A checkout layout the upload doesn't support**: you started inside a submodule, in a clone made with `git clone --separate-git-dir`, `--shared`, or `--reference`, in a checkout with `core.worktree` set, or in a repository that keeps its refs in the reftable format. Start from the main checkout of a clone made with a plain `git clone` instead.
* **A linked worktree with a sparse checkout**: `git sparse-checkout` writes settings to the worktree's own `config.worktree` file, which the upload doesn't accept, so a worktree that has those settings isn't uploaded, and neither is one Claude Code created with [`worktree.sparsePaths`](/docs/en/settings-reference#worktree-sparsepaths). Start from the repository's main checkout instead.
* **Git configuration kept inside the working tree**: your git configuration includes a file that sits inside the checkout, for example an `include.path` entry that points into the repository. Move that file outside the working tree or remove the include, then retry.

On macOS, Linux, and WSL, a partial clone made with `git clone --filter` uploads as a snapshot of its working tree without history, as long as the clone holds every tracked file locally.

For `claude --cloud`, if the repository is on GitHub, you can avoid the upload and its requirements: push your branch, install the Claude GitHub App on the repository, and start the session again so that it clones from GitHub.

### Send follow-ups from the CLI

Once a cloud session is running, wherever it executes, send it a follow-up message from the `claude` CLI on any machine where you're logged in with `claude auth login`. The CLI authenticates with your Anthropic account credentials and sends no local session state, so the command doesn't need to run from the machine that started the session.

The command posts one message and exits:

```bash theme={null}
claude -p "your message" --cloud <session-id>
```

The CLI queues the message into the session and exits without waiting for a reply. Use it to steer a long-running session, queue the next step while the current one is still finishing, or send follow-ups from a [CI script](/docs/en/self-hosted-environments-testing#run-the-test-loop). You can also pipe the message on stdin instead of passing it as an argument: `echo "your message" | claude -p --cloud <session-id>`.

For `<session-id>`, pass the bare ID, such as `session_...` or `cse_...`, or the session's `claude.ai/code/<id>` URL, with or without the scheme or query string. To copy the ID, hover over the session in the sidebar at claude.ai/code, open its **⋯** menu, and select **Copy > Session ID**.

> [!NOTE]
>
> `--cloud` requires a claude.ai account. It's not available when Claude Code is configured for Amazon Bedrock, Google Cloud's Agent Platform, or another third-party provider. An [LLM gateway](/docs/en/llm-gateway) configured only through `ANTHROPIC_BASE_URL` doesn't count as a third-party provider for this check, but you still need to sign in with `claude auth login`. Your organization's `allow_remote_sessions` policy must also be enabled. See [Cloud sessions are disabled by your organization's policy](/docs/en/errors#cloud-sessions-are-disabled-by-your-organizations-policy).

#### Output

When `claude -p --cloud <session-id>` sends your message to a cloud session, it prints the session ID and a link to view the session:

```
Sent to cloud session.
Session ID: session_01HJKLMNOPQRSTUVWXYZ
View: https://claude.ai/code/session_01HJKLMNOPQRSTUVWXYZ?from=cli&m=0
```

Pass `--output-format json` for a machine-readable result: `{ok, session_id, url}` on success, or `{ok: false, session_id, error}` when the send fails, for example when the session is missing or archived. Configuration errors, such as an unsupported provider or a disabled organization policy, print to stderr without JSON. `--output-format stream-json` isn't supported with `--cloud <session-id>`.

If the send fails, see [Errors when sending to a cloud session](#errors-when-sending-to-a-cloud-session).

### Continue a cloud session in your terminal

Pull a cloud session into your terminal using any of these:

* **Using `--teleport`**: from the command line, run `claude --teleport` for an interactive session picker, or `claude --teleport <session-id>` to resume a specific session directly. [`--resume`](/docs/en/sessions#resume-a-session) reopens a conversation from this machine's local history and doesn't list cloud sessions.
* **Using `/teleport`**: inside an existing CLI session, run `/teleport` or `/tp` to open the same session picker without restarting Claude Code.
* **From claude.ai/code**: select **Open in > Terminal (copy command)** from the session menu, then paste the command into your terminal.
* **From inside the cloud session**: type `/teleport` to get the `claude --teleport <session-id>` command for that session. Run that command from a checkout of the session's repository.

When you teleport a session, Claude verifies you're in the correct repository and loads the conversation into your terminal. To get the session's branch too, check the [requirements](#teleport-requirements) and run `claude --teleport`.

> [!NOTE]
>
> If Claude Code has [compacted](/docs/en/context-window#what-survives-compaction) the cloud session, which it does automatically in a long session, the earlier messages it summarized aren't copied to your terminal. Claude continues from the summary. To read the original messages, scroll up in the cloud session on claude.ai or in the Claude mobile app.

The terminal gets its own copy of the session: new work there stays local and doesn't appear in the cloud session on claude.ai or the Claude mobile app. To keep steering from your phone after teleporting, start [`/remote-control`](/docs/en/remote-control#start-a-remote-control-session) in the local session.

#### Teleport requirements

Check these requirements before you teleport a session.

| Requirement | Details |
| - | - |
| Clean git state | Commit your changes first, or stash them when Teleport prompts you. |
| Correct repository | You must run `--teleport` from a checkout of the same repository, not a fork. If you run it from a checkout of a different repository, Claude Code shows an error that names both the session's repository and your checkout's. If Claude Code can't parse your remote into a hostname, for example an SSH host alias like `git@work:owner/repo.git`, it asks you to confirm, and accepts the checkout when the remote's owner and repository name match the session's repository. |
| Branch available | The branch from the cloud session must have been pushed to the remote. If `claude --teleport` prints `was not checked out`, stop any commands Claude is still running in your checkout, then run the git commands it prints in your own terminal. |
| Same account | You must be authenticated to the same claude.ai account used in the cloud session. |

When teleport fetches the session's branch, the fetch never waits for input in your terminal. If git or ssh would ask for a password, a key passphrase, or confirmation of a new SSH host, the fetch fails, and the checkout then works only if your local clone already has the branch. For the two SSH cases, load your key into `ssh-agent` and run `git fetch` once by hand first to record the host.

#### `--teleport` is unavailable

Teleport requires claude.ai subscription authentication. Find the case that matches yours:

* **You're signed in with an API key or Console account**: run `claude auth login` in your shell, then sign in with claude.ai
* **The error names your provider**: see the [error table](#errors-when-sending-to-a-cloud-session)
* **You sign in to claude.ai through an organization**: ask an [Owner](/docs/en/server-managed-settings#access-control) whether [cloud sessions are turned on](/docs/en/errors#cloud-sessions-are-disabled-by-your-organizations-policy)

## Work with sessions

Sessions appear in the sidebar at claude.ai/code. From there you can review changes, share with teammates, archive finished work, or delete sessions.

### Permission modes in cloud sessions

Outside [Projects](/docs/en/claude-projects), you pick a cloud session's [permission mode](/docs/en/permission-modes) from the [mode dropdown](/docs/en/permission-modes#switch-permission-modes), both when you create the session and while it runs.

Claude Code resumes a session in the permission mode it was in when you do either of these:

* Reopen a session whose Anthropic-hosted [environment expired](#environment-expired)
* Send a message to a session that a self-hosted runner [released while it was idle](/docs/en/self-hosted-environments-reference#runner-cli-flags)

### Use a folder on your computer from a cloud session

Connect your computer to a cloud session so Claude can use tools and files that are only on that computer. For example, Claude can run an Xcode build on your Mac, read the result, and keep working in the cloud.

The session runs in the cloud but reaches your computer through Claude Desktop. Keep the app open on your computer, or the cloud session can't access your tools and files.

> [!NOTE]
>
> To run the session itself on your computer and access it from other devices, see [Remote Control](/docs/en/remote-control).
>
> You can connect a computer on Pro, Max, Ultra, and Team plans, in sessions you start yourself outside a [project](/docs/en/claude-projects). The requirements depend on your plan:
>
> * **Pro, Max, and Ultra**: [Claude Desktop](/docs/en/desktop) v5.11492.5 or later on macOS or Linux, or v19.28495.0 or later on x64 Windows. Connecting a Windows computer is rolling out gradually.
> * **Team**: Claude Desktop v19.28495.0 or later on macOS or Linux. An [Owner](/docs/en/server-managed-settings#access-control) also needs to turn on both the **Remote Control** and **Remote tool calling** toggles at [**Organization settings > Claude Code**](https://claude.ai/admin-settings/claude-code).

#### Set up Claude Desktop

To let cloud sessions connect to your computer, open **Settings > Code** or **Settings > Claude Code** in Claude Desktop, scroll to the **Remote Control** group, and make these changes:

* Set the **Use Remote Control from your phone and other devices** dropdown to **Continue and start new sessions** or **Only start new sessions**.
* Under **Cloud sessions on this computer**, turn on the **Let cloud sessions use this computer** toggle, then select the **Allow** button.
* If the folder you want Claude to work in, such as your Xcode project, isn't in the **Folders** list, select the **Add folder** button.

On Windows, if Claude can't use your computer, look for a line under **Folders** that says why.

#### Connect a session to your computer

Start a new cloud session and send a request such as "Run the Xcode build on my Mac". If Claude asks whether you trust the session's repositories, check the list and confirm. Claude then asks to use a folder on your computer. Before you select the **Allow** button, know what connecting changes:

* **Which files Claude uses**: Claude uses the files in that folder, which are separate from the session's cloud copy of your repository. If the folder is a clone of a GitHub repository the session can push to, ask Claude to push its cloud changes and pull them into the folder.
* **What Claude can reach**: commands start in the folder, but Claude can reach files outside it. In [auto mode](/docs/en/permission-modes#eliminate-prompts-with-auto-mode) it runs commands and edits files without asking first. On macOS or Linux, it can also run commands without asking in [plan mode](/docs/en/permission-modes#analyze-before-you-edit-with-plan-mode).
* **How to limit Claude**: add [deny rules](/docs/en/permissions#manage-permissions) to `~/.claude/settings.json` on your computer. On macOS or Linux, also turn on the [sandbox](/docs/en/sandboxing) for shell commands. On Windows, commands run without a sandbox.
* **Sharing and sign-in**: you can't share the session, and it opens only on [trusted devices](/docs/en/remote-control#trusted-devices), so a browser or Desktop app that isn't trusted yet can ask you to sign in again. Both limits stay on the session after you disconnect.

To disconnect your computer on claude.ai or in Desktop, select its label at the top of the session, then the **Disconnect** button.

### Review changes

After Claude pushes its changes to a branch, the **Changes** card in the panel beside the chat shows the lines added and removed, such as `+42 -18`. Click the line counts on the **Changes** card to open the diff view.

* To show the panel when it's hidden, click **Activity panel** or **Show session rail** in the session's title bar.
  * If you don't see either button, open the title bar's **⋯** menu. Select **View options** or **More > View options**, then select **Show session rail**.
* You can also [open **Changes** as a pane](/docs/en/desktop#arrange-your-workspace).

In the diff view, you can comment on lines and compare against another branch:

* **Comment**: leave inline comments on specific lines, then send the comments to Claude with your next message
* **Compare**: the diff view compares the session's changes against its base branch by default. To compare against any other branch in the repository, select **Compare against** and pick one

Claude Code computes these diffs from raw git blob content, so diff drivers and `textconv` filters configured in the repository don't apply.

These steps are covered elsewhere:

* **The full walkthrough, including PR creation**: see [Review and iterate](/docs/en/web-quickstart#review-and-iterate)
* **Having Claude monitor the PR for CI failures and review comments automatically**: see [Auto-fix pull requests](#auto-fix-pull-requests)

#### Troubleshoot a missing file in the diff view

A file you expected can be missing from the diff view's file list when it compares against the base branch:

* **No changes pushed yet**: the list can omit changes made by commands Claude ran, such as a formatter
* **Changes pushed**: the list can omit changes made after the last push

To add a missing change to the list, ask Claude to commit and push.

### Manage context

Cloud sessions support [built-in commands](/docs/en/commands) that produce text output. Commands that only run in the terminal interface, such as `/resume`, aren't available. Commands that open a picker or panel in the terminal behave differently in cloud sessions:

* **`/model`, `/effort`, `/color`, and `/rename`**: pass the value as an argument, for example `/model sonnet`, instead of opening the terminal picker or slider. The argument forms follow each command's [availability notes](/docs/en/commands#all-commands).
* **`/fast`**: toggles [fast mode](/docs/en/fast-mode#use-fast-mode-in-cloud-sessions) for the session when fast mode is [available on your account](/docs/en/fast-mode#requirements). Requires Claude Code v2.1.271 or later in the session's environment.
* **`/config`**: in your browser at claude.ai/code, opens **Settings > Code**. To change a setting for a cloud session, set an [environment variable](/docs/en/cloud-environments#set-environment-variables) on the environment. In a [session that reads your repository's `.claude/settings.json`](/docs/en/settings#settings-in-cloud-sessions), you can instead commit the key to that file.

For context management in a cloud session outside a [project's threads](/docs/en/claude-projects#choose-models-and-let-claude-manage-context):

| Command | Works in cloud sessions | Notes |
| :- | :- | :- |
| `/compact` | Yes | Summarizes the conversation to free up context. Accepts optional focus instructions like `/compact keep the test output` |
| `/context` | Yes | Shows what's currently in the context window |
| `/clear` | Yes | Starts a fresh conversation with empty context in the same cloud session |

On these models, a cloud session can reach the context limit before it compacts:

* Claude Haiku 4.5, Claude Sonnet 4.5, Claude Opus 4.5, and earlier models
* Sonnet 4.6 and Opus 4.6 with [extended context](/docs/en/model-config#extended-context)

On other models, a cloud session compacts automatically before the conversation fills the [auto-compact window](/docs/en/model-config#set-the-auto-compact-window). To compact earlier on any model, set a smaller window, such as `150000`, with [`CLAUDE_CODE_AUTO_COMPACT_WINDOW`](/docs/en/env-vars) in your [environment variables](/docs/en/cloud-environments#set-environment-variables).

#### Use subagents

Claude can spawn [subagents](/docs/en/sub-agents) with the Agent tool to offload research or parallel work into a separate context window, keeping the main conversation lighter. Subagents defined in your repo's `.claude/agents/` directory load automatically. For a project, check [which threads load a repository's subagents](/docs/en/claude-projects#what-threads-pick-up-from-your-repositories).

### Plugin suggestions in the conversation

A card in the conversation that lists one or more [plugins](/docs/en/plugins/overview), with an **Add** button, means Claude is suggesting plugins for your task. Claude can make these suggestions without you asking. You don't have to respond, and Claude carries on with the task either way.

#### Add or remove a suggested plugin

Select **Add** on a plugin to turn it on for your claude.ai account, where it stays on after the session ends. To undo, open the added plugin from the card, select **Manage** to reach the plugin's page on claude.ai, and remove the plugin from that page.

#### Turn off plugin suggestions

To stop Claude from suggesting plugins, deny the `SearchPlugins` and `SuggestPluginInstall` tools with [permission rules](/docs/en/permissions#manage-permissions).

In a [session that reads your repository's `.claude/settings.json`](/docs/en/settings#settings-in-cloud-sessions), commit the rules to that file, listing both tool names under `permissions.deny`:

```json theme={null}
{
  "permissions": {
    "deny": ["SearchPlugins", "SuggestPluginInstall"]
  }
}
```

Claude Code ignores permission rules in the repository's `.claude/settings.json`, including these deny rules, when the [managed settings](/docs/en/managed-settings) that apply to the session set [`allowManagedPermissionRulesOnly`](/docs/en/settings-reference#allowmanagedpermissionrulesonly). In that case, put the rules in those managed settings instead. For other setups, such as a session with several repositories or a cloud thread in a project, see which [settings reach a cloud session](/docs/en/settings#settings-in-cloud-sessions).

### Take back a queued message

If you send a message while Claude is working, the message queues until Claude reads it. To take a queued message back, click the ✕ on it. The text returns to the message box so you can edit it or send something else.

If Claude has already read the message, it stays in the conversation.

### Share sessions

See [Share a cloud or Remote Control session](/docs/en/share-sessions) for how to share a session by link, what recipients can read, and how to stop sharing.

### Archive sessions

Archive a session to remove it from the sidebar's session list. To archive one, hover over it in the sidebar, open its **⋯** menu, and select **Archive**.

#### Find an archived session

To see your archived sessions, go to the [archived sessions list](https://claude.ai/code/sessions?surface=archived) at claude.ai/code. To put one back in the sidebar's session list, hover over it, open its **⋯** menu, and select **Unarchive**.

### Delete sessions

When you delete a session, it disappears from [claude.ai/code](https://claude.ai/code). This action can't be undone. Delete a session from the sidebar, from the session menu, or from the archived sessions list:

* **From the sidebar**: hover over the session, open its **⋯** menu, and select **Delete**
* **From the session menu**: open a session, open the **⋯** menu next to the session title, and select **Delete**
* **From Archived**: [find the archived session](#find-an-archived-session), hover over it, open its **⋯** menu, and select **Delete**

You will be asked to confirm before a session is deleted.

## Auto-fix pull requests

Claude can watch a pull request and automatically respond to CI failures and review comments.

> [!NOTE]
>
> Auto-fix requires the Claude GitHub App to be installed on your repository. If you haven't already, install it from the [GitHub App page](https://github.com/apps/claude).

There are a few ways to turn on auto-fix depending on where the PR came from and what device you're using:

* **PRs created in a cloud session**: open the session at claude.ai/code and find the pull request in the [**Changes** card](#review-changes). Open the **⋯** menu next to the pull request's title and turn on **Auto-fix**
* **From your terminal**: run [`/autofix-pr`](/docs/en/commands#all-commands) while on the PR's branch. Claude Code detects the open PR with `gh`, spawns a cloud session, and turns on auto-fix in one step
* **From the mobile app**: tell Claude to auto-fix the PR, for example "watch this PR and fix any CI failures or review comments"
* **Any existing PR**: paste the PR URL into a session and tell Claude to auto-fix it

To stop monitoring, turn off **Auto-fix** in the pull request's **⋯** menu in the session's [**Changes** card](#review-changes), or tell Claude to stop watching the PR.

In a repository where PR Steward works on your pull requests, the **Auto-fix** toggle is unavailable. A request to auto-fix a pull request that PR Steward is watching fails. See [Auto-fix is unavailable](/docs/en/pr-steward-troubleshooting#auto-fix-is-unavailable).

### How Claude responds to PR activity

When auto-fix is active, Claude receives GitHub events for the PR including new review comments and CI check failures. For each event, Claude investigates and decides how to proceed:

* **Clear fixes**: if Claude is confident in a fix and it doesn't conflict with earlier instructions, Claude makes the change, pushes it, and explains what was done in the session
* **Ambiguous requests**: if a reviewer's comment could be interpreted multiple ways or involves something architecturally significant, Claude asks you before acting
* **Duplicate or no-action events**: if an event is a duplicate or requires no change, Claude notes it in the session and moves on

GitHub does not emit a webhook when the base branch advances and creates a merge conflict, so auto-fix can't react to conflicts on its own. To resolve a conflict, open the session and ask Claude to rebase.

Claude may reply to review comment threads on GitHub as part of resolving them. These replies are posted using your GitHub account, so they appear under your username, but each reply is labeled as coming from Claude Code so reviewers know it was written by the agent and not by you directly.

> [!WARNING]
>
> If your repository uses comment-triggered automation such as Atlantis, Terraform Cloud, or custom GitHub Actions that run on `issue_comment` events, be aware that Claude can reply on your behalf, which can trigger those workflows. Review your repository's automation before enabling auto-fix, and consider disabling auto-fix for repositories where a PR comment can deploy infrastructure or run privileged operations.

## Find high-value work with `/big-bets`

`/big-bets` finds and ranks the large jobs, such as a new feature or a cost fix, that could make or save you the most money. Claude researches your repository or idea in a cloud session, using sources such as your code, issues, git history, and the web. You see an estimate of what each job is worth and choose which jobs Claude works on.

Use `/big-bets` on a work or personal project when you're deciding which large job to take on next, for example:

* **A cost keeps growing**: find work that lowers one of your largest bills
* **You're losing revenue**: find work that collects revenue you haven't billed or keeps customers from leaving
* **A goal seems out of reach**: see what Claude could build, and how long Claude would take compared with a human team
* **You have an idea, with or without a repository**: describe it to see what it could be worth and how it ranks against other jobs

> [!NOTE]
>
> `/big-bets` is in public beta on [some plans](/docs/en/feature-availability#availability-by-subscription-plan). It's unavailable in organizations with the [HIPAA configuration](/docs/en/hipaa-setup#what-developers-see-in-cloud-sessions).
>
> If you see `Ask your admin to turn on /big-bets` on a Team plan, ask an [Owner](/docs/en/server-managed-settings#access-control) to turn on the **Big bets** toggle at [**Organization settings > Claude Code**](https://claude.ai/admin-settings/claude-code).

### Run `/big-bets`

To have Claude find and rank high-value jobs, enter `/big-bets` at the Claude Code prompt or in a [new cloud session](https://claude.ai/code?q=/big-bets). The command requires access to [auto mode](/docs/en/permission-modes#eliminate-prompts-with-auto-mode).

To focus the search on a goal or an idea, add a prompt after the command:

```text theme={null}
/big-bets cut our cloud bill
```

The dialog that opens tells you if the run uploads your repository. After you confirm the run, a cloud session starts in auto mode. Most runs finish within an hour.

To help Claude find more jobs, open the cloud session after it starts and attach your project's bills and usage data. Claude can also use the [connectors](/docs/en/mcp#how-connectors-reach-claude-code) you've set up. To point Claude at one, name it in a message in the session.

### Start a job from the `/big-bets` results

When a `/big-bets` run finishes, Claude posts the results in the cloud session. To have Claude do a job, reply in the session with the job's number. If [artifacts are available](/docs/en/artifacts#availability) to you, you can also open the linked artifact, click **Start** on a job, and send the prepared message.

## Security and isolation

By default, a cloud session runs its shell commands and file edits in an isolated, Anthropic-managed VM. Sessions your organization routes to a [self-hosted environment](/docs/en/self-hosted-environments) run on your own infrastructure instead, where isolation and network egress are your deployment's responsibility.

* **Network access controls**: in Anthropic-hosted environments, network access from the session's VM is limited by default and can be disabled. See [Network access](/docs/en/cloud-environments#network-access) for the access levels, the [default allowed domains](/docs/en/cloud-environments#default-allowed-domains), and the traffic that doesn't go through the allowlist. With network access disabled, Claude Code can still communicate with the Anthropic API, which may allow data to exit the VM.
* **Credential protection**: in Anthropic-hosted environments, git credentials and signing keys stay outside the sandbox, and a proxy authenticates on the session's behalf with scoped credentials. In a self-hosted environment, your deployment supplies git credentials; see [Configure git](/docs/en/self-hosted-environments-deploy#configure-git)
* **Network secrets**: in Anthropic-hosted environments, keys you [add to a cloud environment](/docs/en/cloud-environments#add-network-secrets) are stored outside the sandbox and attached to matching requests after those requests leave the session. A self-hosted environment doesn't have network secrets

## Troubleshooting

For runtime API errors that appear in the conversation such as `API Error: 500`, `529 Overloaded`, `429`, or `Prompt is too long`, see the [Error reference](/docs/en/errors).

### Session creation failed

If a new session fails to start with `Session creation failed` or stalls at provisioning, Claude Code could not allocate a VM for the session.

* Check [status.claude.com](https://status.claude.com) for cloud session incidents
* Retry after a minute, as capacity is provisioned on demand
* Confirm your GitHub connection can reach the repository by following [No repositories appear after connecting GitHub](/docs/en/web-quickstart#no-repositories-appear-after-connecting-github)

### Your new session couldn't start

Your prompt is back in the box you sent it from.

* **Connection lost**: check your internet connection and any VPN or proxy you use, then send your prompt again
* **Server error**: wait a moment, then send your prompt again. If the notice reappears, check [status.claude.com](https://status.claude.com)

### Can't rewind to this message

**Rewind to here** fails with this error on any message except the newest when your session runs on a [self-hosted runner](/docs/en/self-hosted-environments) with Claude Code before v2.1.246. Ask whoever runs your organization's runners to [upgrade them](/docs/en/self-hosted-environments-deploy#pin-the-version).

### Unable to get organization UUID

`claude --cloud` and `claude --teleport` require sign-in with a claude.ai account. If you authenticate with an API key or a Console sign-in instead, or your stored account details are stale, you see a message such as:

* `Unable to get organization UUID`
* ``Cloud sessions need a claude.ai sign-in. Run `claude auth login` (or /login in a local session), then try again.``
* ``Cloud sessions aren't available with this Console sign-in. They need a claude.ai sign-in. Run `claude auth login` (or /login in a local session), then try again.``
* `Couldn't load cloud sessions` in the session picker, when you run `claude --teleport` without a session ID. Before v2.1.328, it read `Couldn't load Claude Code sessions` or `Error loading Claude Code sessions`

Run [`claude auth login`](/docs/en/cli-reference#cli-commands) in your shell to sign in with your claude.ai account, then retry the command. Inside a running session, `/login` does the same. If the error names your provider instead, see the [error table](#errors-when-sending-to-a-cloud-session).

### Branch is not on GitHub

When `claude --cloud` prints a line starting with `Branch <name> is not on GitHub`, the cloud session still starts, but not from your branch. The line names where the session starts instead: a pushed commit from your branch's history, or the repository's default branch. Commits that exist only on your machine and uncommitted changes aren't in the session.

You see this line when, for example, you never pushed the branch, or GitHub deleted it after its pull request merged. If the starting point the line names has what your task needs, use the session as it is. Otherwise, push the branch and start a new session so that it clones your branch.

### Your organization doesn't allow this upload

While the [**Allow self-hosted environments** setting](/docs/en/self-hosted-environments#availability-and-limitations) is on for your organization, a [`/big-bets`](#big-bets) run that needs to upload your repository stops with `Your organization doesn’t allow this upload`. To avoid the upload, push the repository to github.com and install the [Claude GitHub App](#github-authentication-options) on it.

### Remote Control session expired or access denied

`--teleport` connects through the same Remote Control session infrastructure that cloud sessions use, so authentication and session-expiry errors surface with Remote Control wording. You may see `Remote Control session expired` or `Access denied`. The connection token is short-lived and scoped to your account.

* Run `/login` locally to refresh your credentials, then reconnect
* Confirm you are signed in to the same account that owns the session
* If you see `Remote Control may not be available for this organization`, an Owner has not enabled cloud sessions for your organization

### `Sign in again to load this session` in a cloud session

A cloud session can ask you to sign in again after you [connect your computer](#connect-a-session-to-your-computer) to it, even if the **Require trusted devices** setting is off.

To stop the sign-in prompts, move your work to a new cloud session:

1. If the session [can push to a repository](#limitations), sign in and ask Claude to commit and push your work.
2. Start a new cloud session [from the pushed branch](/docs/en/web-quickstart#start-a-task) without connecting your computer.

### Errors when sending to a cloud session

These errors come from running `claude` with [`--cloud <session-id>`](#send-follow-ups-from-the-cli), with or without `-p`. The CLI prefixes errors with `Error: `. A failed delivery is wrapped as `failed to send message to cloud session <id>: <reason>`.

| Message | What it means |
| - | - |
| `Cloud sessions aren't available with <provider>.` | Claude Code is configured for a third-party provider. The message names the provider with the label your configuration uses, such as `Amazon Bedrock` or `Google Vertex AI`. Remove that provider's configuration, for example by unsetting `CLAUDE_CODE_USE_BEDROCK`, and sign in with an Anthropic account (`claude auth login`). |
| `Cloud sessions are disabled by your organization's policy. Contact your organization admin to enable them.` | Your organization's `allow_remote_sessions` policy is off; see [Cloud sessions are disabled by your organization's policy](/docs/en/errors#cloud-sessions-are-disabled-by-your-organizations-policy). If the message instead names a credential this session is using, see [Cloud sessions use your claude.ai login](/docs/en/errors#cloud-sessions-use-your-claude-ai-login). |
| `Couldn't verify your organization's policy for cloud sessions. Check your network connection and try again.` | Claude Code hasn't finished loading your organization's policy, so it refuses the send rather than assume cloud sessions are allowed. Check your network connection and retry. |
| `Cloud sessions aren't available:` followed by a cause | Loading your organization's policy failed, and the rest of the message says how. Act on the cause it names; see [Couldn't verify your organization's policy for cloud sessions](/docs/en/errors#couldnt-verify-your-organizations-policy-for-cloud-sessions). |
| `Attaching to an existing cloud session is not enabled for your account.` | You ran `--cloud <session-id>` without `-p`. Send the message with `claude -p "your message" --cloud <session-id>`. |
| `Session not found: <id>` | The ID or URL doesn't match a session you can access. Check it against the session's claude.ai/code URL. |
| `cloud session <id> is archived and cannot accept new messages` | The session has been archived. Start a new session instead. |
| `--fork-session can't fork a cloud session, so nothing was opened or sent.` | To message the existing cloud session, run `claude -p "your message" --cloud <session-id>` without `--fork-session`. |

### Environment expired

In an Anthropic-hosted environment, a session's VM [pauses](/docs/en/cloud-environments#time-limits) after a period of inactivity and can later be reclaimed. A session counts as inactive while it waits for you to approve an [MCP connector](/docs/en/cloud-environments#network-access) tool call or to sign in to an MCP server. The session can expire during that wait.

An active session's VM is also reclaimed, at most 30 days after it was created.

If the VM was reclaimed, reopen the session from [claude.ai/code](https://claude.ai/code) to provision a fresh VM:

* **Restored**: your conversation history, and tracking of [MCP tasks](/docs/en/mcp#mcp-task-results-in-the-cloud) still running on a connector
* **Not restored**: other background work that was still running or pending, and files that were only on the reclaimed VM, including:
  * **Shell commands**: Claude Code tells Claude which commands stopped. Ask Claude to rerun the ones you still need.
  * **Subagents**: Claude Code tells Claude which subagents stopped, and which of those can be [resumed](/docs/en/sub-agents#resume-subagents) instead of started over. Ask Claude to continue their work.
  * **Session-scoped scheduled tasks**: Ask Claude to [schedule the tasks](/docs/en/scheduled-tasks) again, or rerun your earlier `/loop` command.
  * **Unpushed commits and file edits**: To keep future work in a session that [can push to a repository](#limitations), ask Claude to commit and push as you go.

## Limitations

Before relying on cloud sessions for a workflow, account for these constraints:

* **Rate limits**: cloud sessions share rate limits with all other Claude and Claude Code usage within your account. Running multiple tasks in parallel consumes more rate limits proportionately.
* **Time limits**: commands Claude runs and SessionStart hooks have default timeouts you can change, and a setup script is cached only when it finishes in roughly five minutes. See [Time limits](/docs/en/cloud-environments#time-limits)
* **Platform restrictions**: repository cloning in Anthropic-hosted environments and pull request creation require GitHub. Self-hosted [GitHub Enterprise Server](/docs/en/github-enterprise-server) instances are supported for Team and Enterprise plans. You can send a GitLab, Bitbucket, or other non-GitHub repository to a cloud session as a [local bundle](#send-local-repositories-without-github) by setting `CCR_FORCE_BUNDLE=1`, but the session can't push results back to that remote
  * **Self-hosted environments**: for a repository on another git host, see the [requirements for starting a session with `--environment`](/docs/en/self-hosted-environments-deploy#start-a-session-on-a-repository-outside-github).

## Related resources

* [Cloud environments](/docs/en/cloud-environments): configure network access, environment variables, and setup scripts for cloud sessions
* [Projects](/docs/en/claude-projects): one conversation where Claude coordinates parallel cloud sessions on your repositories and reports back
* [Ultrareview](/docs/en/ultrareview): run a deep multi-agent code review in a cloud sandbox
* [Cloud scheduled tasks](/docs/en/routines): automate work on a schedule, via API call, or in response to GitHub events
* [Hooks configuration](/docs/en/hooks): run scripts at session lifecycle events
* [All settings](/docs/en/settings-reference): all configuration options
* [Security](/docs/en/security): isolation guarantees and data handling
* [Data usage](/docs/en/data-usage): what Anthropic retains from cloud sessions
* [Claude Tag](https://claude.com/docs/claude-tag/overview): an organization-managed @Claude in Slack that runs on the same cloud infrastructure