# Explore the .claude directory
Source: https://code.claude.com/docs/en/claude-directory

Where Claude Code reads CLAUDE.md, settings.json, hooks, skills, commands, subagents, workflows, rules, and auto memory. Explore the .claude directory in your project and ~/.claude in your home directory.

`.claude` is a directory where you keep Claude Code configuration, such as instructions, settings, skills, and subagents.

## Explore the directory

This file tree shows your project's `.claude` directory, the [`~/.claude` directory](#directory-locations) in your home directory, and related files next to them, such as `CLAUDE.md`. Click files in the tree to see what each one does, when it loads, and an example.

**`CLAUDE.md`**

**When it loads**: Loaded into context at session start

Project-specific instructions that shape how Claude works in this repository. Put your conventions, common commands, and architectural context here.

**`.mcp.json`**

**When it loads**: In interactive sessions, MCP servers you've [approved](/docs/en/mcp#project-scope) load when the session begins. Tool schemas are deferred by default and load on demand via [tool search](/docs/en/mcp#scale-with-mcp-tool-search)

Configures Model Context Protocol (MCP) servers that give Claude access to external tools: databases, APIs, browsers, and more. This file holds the project-scoped servers your whole team uses. Personal servers you want to keep to yourself go in `~/.claude.json`.

**`.worktreeinclude`**

**When it loads**: Read when Claude creates a [git worktree](/docs/en/worktrees) via `--worktree`, the `EnterWorktree` tool, or subagent `isolation: worktree`

Lists gitignored files to copy from your main repository into each new worktree. Worktrees are fresh checkouts, so untracked files like `.env` are missing by default. Patterns here use `.gitignore` syntax. Only files that match a pattern and are also gitignored get copied.

**`.claude/`**

Project settings, rules, skills, subagents, and other configuration. If you use git, commit most of these files to share them, and keep personal ones such as `settings.local.json` out of your commits.

**`.claude/settings.json`**

**When it loads**: Read at session start. Most edits [apply to the running session](/docs/en/settings#when-edits-take-effect)

Settings that Claude Code applies directly. Permissions control which commands and tools Claude can use; hooks run your scripts at specific points in a session. Unlike CLAUDE.md, which Claude reads as guidance, these are enforced whether Claude follows them or not.

This file ranks above `~/.claude/settings.json` and below `.claude/settings.local.json`, the `--settings` flag, and managed settings in [settings precedence](/docs/en/settings#settings-precedence). For most single-value keys, such as `model`, Claude Code uses the highest-ranked value. Most lists, such as `permissions.allow`, [merge across files](/docs/en/settings#lists-merge-instead-of-overriding).

**`.claude/settings.local.json`**

**When it loads**: Read at session start. Most edits [apply to the running session](/docs/en/settings#when-edits-take-effect)

Your personal settings for this project. Same JSON format as `settings.json`, gitignored when Claude Code saves a setting to it.

This file ranks above `.claude/settings.json` and below the `--settings` flag and managed settings in [settings precedence](/docs/en/settings#settings-precedence). For most single-value keys, such as `model`, Claude Code uses the highest-ranked value. Most lists, such as `permissions.allow`, [merge across files](/docs/en/settings#lists-merge-instead-of-overriding).

**`.claude/rules/`**

**When it loads**: Rules without `paths:` frontmatter load at session start. Rules with `paths:` load [on demand](/docs/en/memory#path-specific-rules) for matching files

Project instructions split into topic files. Like CLAUDE.md, rules are guidance that Claude Code doesn't enforce. For enforced behavior use [hooks](/docs/en/hooks) or [permissions](/docs/en/permissions).

**`.claude/skills/`**

**When it loads**: Invoked with `/skill-name` or when Claude matches the task to a skill

Each skill is a folder with a `SKILL.md` file plus any supporting files it needs. By default, both you and Claude can invoke a skill. Use [frontmatter](/docs/en/skills#frontmatter-reference) to control that: `disable-model-invocation: true` so Claude can't invoke a skill like `/deploy` on its own, or `user-invocable: false` so only Claude can invoke the skill.

**`.claude/commands/`**

**When it loads**: Invoked with `/command-name` or when Claude matches the task to a command

Holds single-file commands: a prompt saved as `.claude/commands/deploy.md` runs as `/deploy`. For a new command, use a [skill](#ce-skills), which can bundle reference docs, templates, or scripts alongside the prompt.

**`.claude/output-styles/`**

**When it loads**: Read at startup in the terminal, so restart Claude Code after you add or edit a style

Each Markdown file defines an [output style](/docs/en/output-styles#how-output-styles-work), a set of instructions that adjusts how Claude works. To share a style, such as a review mode, with everyone on the project, commit it here. See [`~/.claude/output-styles/`](#ce-global-output-styles) for how to select one.

**`.claude/agents/`**

**When it loads**: Each subagent runs in its own context window when you or Claude invoke it

Each Markdown file with `name` and `description` frontmatter defines a subagent with its own system prompt, tool access, and optionally its own model. Useful for parallel work or isolated tasks.

**`.claude/workflows/`**

**When it loads**: Loaded at startup when [workflows are on](/docs/en/workflows). Each saved workflow runs as a `/<name>` command

Each `.js` file is a [dynamic workflow](/docs/en/workflows): a script the runtime executes to spawn and coordinate many subagents. To add one, have Claude write a workflow, then run `/workflows` in the session and save it here.

**`.claude/agent-memory/`**

**When it loads**: First 200 lines of a subagent's `MEMORY.md`, capped at 25KB, loaded into its system prompt when the subagent runs

Subagents with [`memory: project`](/docs/en/sub-agents#enable-persistent-memory) in their frontmatter get a dedicated memory directory here while [auto memory](/docs/en/memory#auto-memory) is on. Each subagent reads and writes its own `MEMORY.md`, separate from your main session's auto memory in `~/.claude/projects/`.

**`.claude/agent-memory/<agent-name>/MEMORY.md`**

**When it loads**: First 200 lines, capped at 25KB, loaded into the subagent's system prompt when the subagent runs

An index of the notes the subagent has saved. The subagent creates and updates this file itself, in the same format as your main [auto memory](/docs/en/memory#storage-location) index.

**`~/.claude.json`**

**When it loads**: Read at session start for your preferences and MCP servers. Claude Code writes back to it when you change a [global config option](/docs/en/settings-reference#global-config-settings) in `/config` or trust a project folder

Holds account details, per-project trust decisions, your personal MCP servers, and UI toggles.

**`~/.claude/`**

The global counterpart to your project [`.claude/`](#ce-dot-claude) directory. Configuration files in this directory apply to you in every project on this machine.

**`~/.claude/CLAUDE.md`**

**When it loads**: Loaded at session start in every project on this machine

Your global instruction file. Loaded alongside the project CLAUDE.md. If the two conflict, Claude may follow either one. Keep this file to preferences that apply everywhere: response style, commit format, personal conventions.

**`~/.claude/settings.json`**

**When it loads**: Read at session start. Most edits [apply to the running session](/docs/en/settings#when-edits-take-effect)

Same format as project `settings.json`: permissions, hooks, model, and environment variables. Put settings here that you want in every project, like allow rules, a preferred model, or a notification hook.

This file ranks below the project's settings files, the `--settings` flag, and managed settings in [settings precedence](/docs/en/settings#settings-precedence). For most single-value keys, such as `model`, Claude Code uses the highest-ranked value. Most lists, such as `permissions.allow`, [merge across files](/docs/en/settings#lists-merge-instead-of-overriding).

**`~/.claude/keybindings.json`**

**When it loads**: Read at session start and hot-reloaded when you edit the file

Rebind keyboard shortcuts in the interactive CLI. Run `/keybindings` in a session to create or open this file. Check the [reserved shortcuts](/docs/en/keybindings#reserved-shortcuts) before you pick a key.

**`~/.claude/themes/`**

**When it loads**: Read at session start and [hot-reloaded](/docs/en/terminal-config#create-a-custom-theme) when files change. Listed in `/theme`

Each `.json` file defines a custom color theme: a built-in `base` preset plus an `overrides` map of color tokens. Run `/theme` in a session to create one, or write the JSON yourself. Selecting a custom theme stores `custom:<slug>` as your theme preference.

**`~/.claude/projects/`**

**When it loads**: The current project's `memory/MEMORY.md` loads at session start while auto memory is on. The topic files it lists are read on demand

Holds [auto memory](/docs/en/memory#auto-memory), the notes Claude saves across sessions: your role and preferences, corrections you give it, project decisions, and where to find information outside the project. Each project gets its own memory directory keyed by the repository path.

**`~/.claude/projects/<project>/memory/MEMORY.md`**

**When it loads**: First 200 lines, capped at 25KB, loaded at session start while [auto memory](/docs/en/memory#auto-memory) is on

An index pointing to topic files for detail. Claude creates and updates this file as it works. You can edit or delete it.

**`~/.claude/projects/<project>/memory/user_role.md`**

**When it loads**: Claude reads this when a related task comes up

An example of a topic file. Claude saves each memory in its own topic file, picks the filename, and lists it in `MEMORY.md`.

**`~/.claude/rules/`**

**When it loads**: Rules without `paths:` frontmatter load at session start. Rules with `paths:` load [on demand](/docs/en/memory#path-specific-rules) for matching files

Same format as project [`.claude/rules/`](#ce-rules), applied to every project on this machine. Use this for conventions you want across all your work, like personal code style or commit message format.

**`~/.claude/skills/`**

**When it loads**: Invoked with `/skill-name` or when Claude matches the task to a skill

Skills you built for yourself, available in all your projects on this machine. Same format as project [`.claude/skills/`](#ce-skills).

**`~/.claude/commands/`**

**When it loads**: Invoked with `/command-name` or when Claude matches the task to a command

Same format as project [`.claude/commands/`](#ce-commands), available in all your projects on this machine.

**`~/.claude/output-styles/`**

**When it loads**: Read at startup in the terminal, so restart Claude Code after you add or edit a style

Each Markdown file defines an [output style](/docs/en/output-styles#how-output-styles-work), a set of instructions that adjusts how Claude works. Use a style to adapt Claude Code for uses beyond coding, or to add teaching or review modes.

Select a built-in or custom style with `/output-style` or `/config` in a session, or with the `outputStyle` key in settings. Styles here are available in every project on this machine. If a project style has the same name, Claude Code uses the project's style.

**`~/.claude/agents/`**

**When it loads**: Each subagent runs in its own context window when you or Claude invoke it

Subagents defined here are available across all your projects on this machine. Same format as project [`.claude/agents/`](#ce-agents).

**`~/.claude/workflows/`**

**When it loads**: Loaded at startup when [workflows are on](/docs/en/workflows). Each saved workflow runs as a `/<name>` command

Workflow scripts saved here are available across all your projects on this machine. A project workflow with the same name in `.claude/workflows/` takes precedence.

**`~/.claude/agent-memory/`**

**When it loads**: First 200 lines of a subagent's `MEMORY.md`, capped at 25KB, loaded into its system prompt when the subagent runs

Subagents with `memory: user` in their frontmatter store knowledge here while [auto memory](/docs/en/memory#auto-memory) is on. That knowledge persists across all projects. For project-scoped subagent memory, see [`.claude/agent-memory/`](#ce-agent-memory).

## What's not shown

The explorer covers files you author and edit. A few related files live elsewhere:

| File | Location | Purpose |
| - | - | - |
| `managed-settings.json` | System-level, varies by OS | Enterprise-enforced settings that your own settings files and `--settings` values can't override, apart from [narrow exceptions](/docs/en/settings#exceptions-to-managed-settings-precedence). See [where to save the file](/docs/en/managed-settings#deploy-a-managed-settings-file) and [which managed source Claude Code uses](/docs/en/managed-settings#precedence-within-the-managed-tier). |
| `CLAUDE.local.md` | Project root | Your private preferences for this project, loaded alongside CLAUDE.md. Create it manually and add it to `.gitignore`. |
| `AGENTS.md` | Project root, `.claude/`, or any directory | Project instructions you write for AI coding agents. Claude Code can [load it](/docs/en/memory#agents-md) in place of a `CLAUDE.md`. |
| Installed plugins | `~/.claude/plugins` | Cloned marketplaces, installed plugin versions, the `installed_plugins.json` install record, and per-plugin data, managed by `claude plugin` commands. Plugins [synced from your claude.ai account](/docs/en/plugins/loading#synced-plugins) download into `~/.claude/plugins/synced/`. For a plugin installed from a marketplace [`command` source](/docs/en/plugins/marketplace-reference#command-plugin-source) in link mode, Claude Code stores links here instead of a copy, and the plugin's files stay in the directory the command prints. A `command` source requires Claude Code v2.1.229 or later. A plugin listed by relative path in a marketplace you added from a local path also [loads in place](/docs/en/plugins/loading#find-plugins-on-disk) from its source directory rather than from a cache copy. See [plugin caching](/docs/en/plugins/loading#find-plugins-on-disk) for how orphaned versions are cleaned up. |

`~/.claude` also holds data Claude Code writes as you work: transcripts, prompt history, file snapshots, caches, and logs. See [application data](#application-data) below.

## Directory locations

A `.claude` directory applies to one project or to all your projects, depending on where you put it:

* **In a project**: `.claude/` applies to [that project](/docs/en/settings#where-settings-live). If you use git, commit [most of its files](#file-reference) to share them.
* **In your home directory**: `~/.claude` applies to all your projects on this machine. On Windows, the path is `%USERPROFILE%\.claude`.

To keep your personal settings, session history, and plugins in a directory other than `~/.claude`, set the [`CLAUDE_CONFIG_DIR`](/docs/en/env-vars) environment variable.

## Choose the right file

Different kinds of customization live in different files.

The following table shows where common changes belong:

| You want to | Edit | Scope | Reference |
| :- | :- | :- | :- |
| Give Claude project context and conventions | `CLAUDE.md` | project or global | [Memory](/docs/en/memory) |
| Allow or block specific tool calls | `settings.json` `permissions` or `hooks` | project or global | [Permissions](/docs/en/permissions), [Hooks](/docs/en/hooks) |
| Run a script before or after tool calls | `settings.json` `hooks` | project or global | [Hooks](/docs/en/hooks) |
| Set environment variables for the session | `settings.json` `env` | project or global | [Settings](/docs/en/settings-reference#env) |
| Keep personal overrides out of git | `settings.local.json` | project only | [Settings scopes](/docs/en/settings#where-settings-live) |
| Add a prompt or capability you invoke with `/name` | `skills/<name>/SKILL.md` | project or global | [Skills](/docs/en/skills) |
| Define a specialized subagent with its own tools | `agents/*.md` | project or global | [Subagents](/docs/en/sub-agents) |
| Orchestrate many subagents from a script | `workflows/*.js` | project or global | [Dynamic workflows](/docs/en/workflows) |
| Connect external tools over MCP | `.mcp.json` | project only | [MCP](/docs/en/mcp) |
| Change how Claude formats responses | `output-styles/*.md` | project or global | [Output styles](/docs/en/output-styles) |

## File reference

This table lists every file the explorer covers. Project-scope files live in your repo under `.claude/` (or at the root for `CLAUDE.md`, `.mcp.json`, and `.worktreeinclude`). Global-scope files live in `~/.claude/` and apply across all projects.

> [!NOTE]
>
> Several things can override what you put in these files:
>
> * [Managed settings](/docs/en/server-managed-settings) deployed by your organization take precedence over every settings file and `--settings` value, apart from the [exceptions under Settings precedence](/docs/en/settings#exceptions-to-managed-settings-precedence)
> * CLI flags like `--permission-mode` or `--settings` override `settings.json` for that session
> * Some environment variables take precedence over their equivalent setting, but this varies: check the [environment variables reference](/docs/en/env-vars) for each one
>
> See [settings precedence](/docs/en/settings#settings-precedence) for the full order.

Click a filename to open that node in the explorer above.

| File | Scope | Commit | What it does | Reference |
| - | - | - | - | - |
| [`CLAUDE.md`](#ce-claude-md) | Project and global | ✓ | Instructions loaded every session | [Memory](/docs/en/memory) |
| [`rules/*.md`](#ce-rules) | Project and global | ✓ | Topic-scoped instructions, optionally path-gated | [Rules](/docs/en/memory#organize-rules-with-claude/rules/) |
| [`settings.json`](#ce-settings-json) | Project and global | ✓ | Permissions, hooks, env vars, model defaults | [Settings](/docs/en/settings) |
| [`settings.local.json`](#ce-settings-local-json) | Project only | | Your personal overrides, gitignored when Claude Code saves a setting to it | [Settings scopes](/docs/en/settings#where-settings-live) |
| [`.mcp.json`](#ce-mcp-json) | Project only | ✓ | Team-shared MCP servers | [MCP scopes](/docs/en/mcp#mcp-installation-scopes) |
| [`.worktreeinclude`](#ce-worktreeinclude) | Project only | ✓ | Gitignored files to copy into new worktrees | [Worktrees](/docs/en/worktrees#copy-gitignored-files-into-worktrees) |
| [`skills/<name>/SKILL.md`](#ce-skills) | Project and global | ✓ | Reusable prompts invoked with `/name` or auto-invoked | [Skills](/docs/en/skills) |
| [`commands/*.md`](#ce-commands) | Project and global | ✓ | Single-file prompts; same mechanism as skills | [Skills](/docs/en/skills) |
| [`output-styles/*.md`](#ce-output-styles) | Project and global | ✓ | Custom instruction sets that adjust how Claude works | [Output styles](/docs/en/output-styles) |
| [`agents/*.md`](#ce-agents) | Project and global | ✓ | Subagent definitions with their own prompt and tools | [Subagents](/docs/en/sub-agents) |
| [`workflows/*.js`](#ce-workflows) | Project and global | ✓ | Dynamic workflow scripts written by Claude and saved from `/workflows`; each saved workflow runs as a `/<name>` command | [Dynamic workflows](/docs/en/workflows) |
| [`agent-memory/<name>/`](#ce-agent-memory) | Project and global | ✓ | Persistent memory for subagents | [Persistent memory](/docs/en/sub-agents#enable-persistent-memory) |
| [`~/.claude.json`](#ce-claude-json) | Global only | | App state, account details, UI toggles, personal MCP servers. If it's missing, Claude Code creates it when you start a session or run a subcommand such as `claude auth status`, but not for `--version` or `--help`. | [Global config](/docs/en/settings-reference#global-config-settings) |
| [`projects/<project>/memory/`](#ce-global-projects) | Global only | | Auto memory: Claude's notes to itself across sessions | [Auto memory](/docs/en/memory#auto-memory) |
| [`keybindings.json`](#ce-keybindings) | Global only | | Custom keyboard shortcuts | [Keybindings](/docs/en/keybindings) |
| [`themes/*.json`](#ce-themes) | Global only | | Custom color themes | [Custom themes](/docs/en/terminal-config#create-a-custom-theme) |

## Frontmatter fields by file

Skills, command files, subagents, output styles, and rules read their configuration from YAML [frontmatter](/docs/en/glossary#frontmatter) at the top of the file, and each accepts its own set of fields. This table lists the field names for each file and links to the reference that describes them.

| File | Frontmatter fields | Reference |
| - | - | - |
| `skills/<name>/SKILL.md` | `name`, `description`, `when_to_use`, `argument-hint`, `arguments`, `disable-model-invocation`, `user-invocable`, `allowed-tools`, `disallowed-tools`, `model`, `effort`, `context`, `agent`, `background`, `hooks`, `paths`, `shell`, `metadata`, `license`, `compatibility` | [Skill frontmatter](/docs/en/skills#frontmatter-reference) |
| `commands/*.md` | The skill fields except `name` and `paths` | [Skill frontmatter](/docs/en/skills#frontmatter-reference) |
| `agents/*.md` | `name`, `description`, `tools`, `disallowedTools`, `model`, `permissionMode`, `maxTurns`, `autoCompactWindow`, `skills`, `mcpServers`, `hooks`, `memory`, `background`, `effort`, `isolation`, `color`, `initialPrompt`, `omitClaudeMd`, `experimental` | [Subagent frontmatter](/docs/en/sub-agents#supported-frontmatter-fields) |
| `output-styles/*.md` | `name`, `description`, `keep-coding-instructions`, `force-for-plugin` | [Output style frontmatter](/docs/en/output-styles#frontmatter) |
| `rules/*.md` | `paths` | [Rule frontmatter](/docs/en/memory#rules-frontmatter-reference) |

Agents shipped in a [plugin](/docs/en/plugins/components#agents) honor a subset of the subagent fields.

## Troubleshoot configuration

If a setting, hook, or file isn't taking effect, see [Debug your configuration](/docs/en/debug-your-config) for the inspection commands and a symptom-first lookup table.

## Application data

Beyond the config you author, `~/.claude` holds data Claude Code writes during sessions. These files are plaintext. Anything that passes through a tool is written to a transcript on disk: file contents, command output, pasted text.

The transcript can also hold what Claude Code sends the model with your messages:

* The system prompt
* Tool definitions
* Request parameters
* The instruction files it loaded, such as CLAUDE.md

### Cleaned up automatically

Claude Code deletes the files in the paths below once they're older than [`cleanupPeriodDays`](/docs/en/settings-reference#cleanupperioddays), as long as it can safely determine the retention period. The default is 30 days and the minimum is 1; setting `0` fails with a validation error. The same age cutoff applies to automatic removal of [orphaned worktrees](/docs/en/worktrees#clean-up-subagent-and-background-session-worktrees).

| Path under `~/.claude/` | Contents |
| - | - |
| `projects/<project>/<session>.jsonl` | Conversation transcript: messages, tool calls, and tool results, plus the system prompt, tool definitions, and parameters of the requests Claude Code sent the model |
| `projects/<project>/<session>.orphaned-<timestamp>-<suffix>.jsonl`, `projects/<project>/<session>.jsonl.superseded-<timestamp>` | A previous transcript for the session that Claude Code set aside instead of overwriting or deleting it. It doesn't appear in the session picker |
| `projects/<project>/<session>/subagents/` | [Subagent](/docs/en/sub-agents) transcripts in the same format as the session transcript, removed with the parent session transcript when it ages out |
| `projects/<project>/<session>/tool-results/` | Large tool outputs spilled to separate files, your messages that were too long to send in full, and full-size copies of [images that MCP tools return](/docs/en/mcp#images-in-tool-results) |
| `projects/<project>/<session>/mcp-tasks/` | What a resumed session needs to follow its running [MCP tasks](/docs/en/mcp#mcp-tasks-that-run-on-the-server) again, and the results of finished tasks that Claude hasn't read yet |
| `projects/<project>.<hash>/connector-downloads/` | Files Claude [saved from a connector](https://support.claude.com/en/articles/18534325-send-files-to-connected-apps-and-save-files-from-them#h_4c5bd074f6) |
| `file-history/<session>/` | Pre-edit snapshots of files Claude changed, used for [checkpoint restore](/docs/en/checkpointing), and on v2.1.359 or later, copies of some gitignored `.env` files from [removed worktrees](/docs/en/worktrees#clean-up-worktrees) |
| `plans/` | Plan files written during [plan mode](/docs/en/permission-modes#analyze-before-you-edit-with-plan-mode) |
| `debug/` | Per-session debug logs, written while debug logging is on, such as when you start with [`--debug`](/docs/en/cli-reference#cli-flags) or run `/debug` |
| `child-logs/` | Per-session logs from [`claude remote-control`](/docs/en/remote-control#start-a-remote-control-session). This directory stays in `~/.claude` if you set the [`CLAUDE_CONFIG_DIR`](/docs/en/env-vars) variable. |
| `paste-cache/` | Contents of large pastes |
| `image-cache/<session>/` | Attached images saved by Claude Code v2.1.274 and earlier. Later versions save pasted and attached images in a per-session `images/` directory under the temp directory that [`CLAUDE_CODE_TMPDIR`](/docs/en/env-vars) controls. The sweep removes other sessions' leftover directories in `image-cache/` without waiting for the `cleanupPeriodDays` cutoff. |
| `uploads/<session>/` | Files you attach from the web or mobile app, and photos you attach from the mobile app, when messaging a [Remote Control](/docs/en/remote-control) session. An attachment to a [cloud session](/docs/en/claude-code-on-the-web) is saved in that session's own cloud environment instead, not on your machine. |
| `dev-mods/<session>/` | [Mods that Claude wrote](/docs/en/plugins/mods/create#ask-claude-for-a-mod) during the session |
| `session-env/` | Per-session environment metadata |
| `tasks/` | Task lists written by the task tools, one directory per list |
| `shell-snapshots/` | Aliases, functions, and shell options applied by the [Bash tool](/docs/en/tools-reference#bash-tool-behavior) to each command. Removed on clean exit. The sweep clears any left after a crash. |
| `backups/` | Earlier versions of `~/.claude.json`, copied when Claude Code rewrites the file. Claude Code keeps the five newest copies, plus a copy of any version it couldn't parse. Past the age cutoff, the last copy that holds your configuration is deleted too. If the current file parses, holds your configuration, and is under 8 MiB, you're left with a new copy of it. |
| `feedback-bundles/` | Redacted transcript archives written by `/feedback` on third-party providers or when no Anthropic credentials are configured, for sending to your Anthropic account team |
| `feedback/drafts/` | Unsent drafts from [Claude-drafted feedback](/docs/en/tools-reference#sendfeedback-tool-behavior), which was removed. Swept after `cleanupPeriodDays` or 30 days, whichever is shorter. |
| `usage-data/` | `report.html` and timestamped report copies written by [`/insights`](/docs/en/costs#analyze-your-usage-patterns), plus cached per-session analysis data used to build them |
| `skills/.trash/`, `plugins/.trash/` | [Skills](/docs/en/skills#how-synced-skills-behave) and [plugins](/docs/en/plugins/loading#synced-plugins) that the claude.ai sync removed, such as after you turn one off on claude.ai or stop syncing. Recover them here. Claude Code can delete a folder before the age cutoff when it's over 7 days old and has three newer copies, or when `.trash/` holds over 1,024 folders |
| `plugins/installed_plugins.set-aside.<date>.<hash>.json`, `plugins/installed_plugins.unreadable.<date>.<hash>.kept` | Dated copies Claude Code makes before rewriting [`installed_plugins.json`](/docs/en/plugins/loading#find-plugins-on-disk): install records it dropped, and the contents of a file it couldn't read. |
| `plugins/data/.set-aside/` | Data directories of plugins from a marketplace that your organization replaced with one of the same name. Their age counts from the day Claude Code moved them, and a shorter `cleanupPeriodDays` in project settings doesn't apply. To keep one, move it somewhere else before the sweep deletes it. |
| `plugins/mcpb/` | The files Claude Code extracted from the [MCP bundles](/docs/en/plugins/components#include-a-packaged-mcpb-server) that plugins declare. A bundle's age counts from the last session that used it. |
| `todos/`, `statsig/`, `logs/` | Legacy directories that Claude Code no longer writes to. |

On v2.1.361 or later, Claude Code also deletes the files that [`/copy`](/docs/en/commands) saves in Claude Code's [temp directory](#session-scratchpad-directory) once they're older than `cleanupPeriodDays`. To keep a saved file such as `response.md`, move it out of the temp directory.

Session files in `sessions/`, auto memory, and Claude Desktop and Cowork transcripts each follow their own retention rule:

* **`sessions/`**: contains small files for each running session, including one used to detect concurrent sessions and crashes. Claude Code removes each file when its session exits and can clear crash leftovers when a later session starts.

  Claude Code can't tell from these files whether a session on another machine or in another container is running. If you share `~/.claude` between several machines or containers, a running session can be missing from [`claude agents --json`](/docs/en/agent-view#list-sessions-as-json).
* **`seed-admin/`**: scratch git directories Claude Code makes while packaging your repository for an [ultrareview](/docs/en/ultrareview) or a [cloud session upload](/docs/en/claude-code-on-the-web#send-local-repositories-without-github). When an upload ends, or in a later session if it was interrupted, Claude Code removes that upload's directory and leaves `seed-admin/` in place.
* **Auto memory**: the sweep doesn't delete the memory files in a project's [auto memory](/docs/en/memory#auto-memory) directory, `projects/<project>/memory/`. Claude Code removes that directory only if it has been empty for the whole retention period. Before v2.1.228, the sweep treated folders inside the memory directory as session data and could delete old files beneath it.
* **Claude Desktop and Cowork transcripts**: see [Code tab transcript retention](#code-tab-transcript-retention) and [Cowork transcript retention](#cowork-transcript-retention).

Claude Code skips the age-based sweep in these cases:

* **Bare mode**: when you run `claude -p` with [`--bare`](/docs/en/headless#start-faster-with-bare-mode), Claude Code doesn't run the sweep in that session.
* **Paused sweep**: if Claude Code can't safely determine the retention period, it pauses the sweep; the [`retention_sweep` event](/docs/en/monitoring-usage#retention-sweep-event) reports why. When the cause is a settings file that can't be read or parsed, or settings errors with `cleanupPeriodDays` or `desktopSessionCleanupPeriodDays` set, `/status` shows a warning until you fix the cause.

When [managed settings](/docs/en/managed-settings) provide `cleanupPeriodDays`, Claude Code runs the sweep at the managed value even when a lower-priority settings file has errors.

To check that the machines in your organization run the sweep with the retention period you set, see [Check the retention sweep](/docs/en/monitoring-usage#check-the-retention-sweep).

#### Code tab transcript retention

By default, Claude Code keeps transcripts of sessions you started or last continued in Claude Desktop's [Code tab](/docs/en/desktop) at any age. To set a limit, see the [`desktopSessionCleanupPeriodDays`](/docs/en/settings-reference#desktopsessioncleanupperioddays) setting and its version requirement.

Claude Code ignores any limit and deletes these transcripts after `cleanupPeriodDays` when your organization's configuration requires it, for example:

* `cleanupPeriodDays` from [managed settings](/docs/en/managed-settings#where-each-mechanism-stores-the-policy) is in effect
* The [HIPAA configuration applies to your sessions](/docs/en/hipaa-setup#check-how-developers-sign-in-and-connect)

#### Cowork transcript retention

Claude Code doesn't delete the transcripts of a closed local Cowork session, however old they are. Claude Desktop can delete them, for example under the [HIPAA configuration](https://claude.com/docs/cowork/hipaa-setup#when-claude-desktop-deletes-cowork-tasks). While a session is open, Claude Code can delete transcripts that the session no longer uses, such as when `cleanupPeriodDays` from [managed settings](/docs/en/managed-settings#where-and-when-a-policy-applies) is in effect in the session.

### Session scratchpad directory

The scratchpad is a per-session directory that Claude Code gives Claude for temporary files: intermediate results, helper scripts, and drafts that don't belong in your project. When Claude says it saved something "to the scratchpad", the file is there. Claude uses it instead of `/tmp`, and can create, edit, and read files in it without a permission prompt.

To get the scratchpad's exact path, ask Claude. Claude Code creates the scratchpad inside its temp directory. These are the temp directory's paths on each platform:

* **macOS**: `/private/tmp/claude-<uid>/`
* **Linux**: `/tmp/claude-<uid>/`, or `$TMPDIR/claude-<uid>/` when `$TMPDIR` is set
* **Windows**: `%TEMP%\claude\`

To move the temp directory, set the [`CLAUDE_CODE_TMPDIR`](/docs/en/env-vars) environment variable. Hooks receive the current session's scratchpad path in the [`scratchpad_dir`](/docs/en/hooks#common-input-fields) field.

Scratchpad files last as long as the session's transcript: the [retention sweep](#cleaned-up-automatically) deletes the scratchpad when it deletes the transcript, and [`claude purge`](#clear-local-data) doesn't touch the temp directory. Because the scratchpad sits under the system temp location, your operating system can also clear it, such as on restart. To keep something Claude wrote there, ask Claude to move it into your project.

A session has a scratchpad only when all of these hold:

* You're signed in with a claude.ai account rather than an API key
* The session uses the Anthropic API, not Amazon Bedrock, Google Cloud's Agent Platform, or Microsoft Foundry
* [`enableArtifact`](/docs/en/settings-reference#enableartifact) isn't set to `false`

### Kept until you delete them

Apart from the rows that say otherwise, the retention cleanup sweep doesn't remove the paths below, and Claude Code keeps them until you delete them.

| Path under `~/.claude/` | Contents |
| - | - |
| `history.jsonl` | Prompts you've typed, with timestamp and project path. Used for up-arrow recall, `Ctrl+R` history search, and `!` shell-command completion. Each sweep removes the entries older than `cleanupPeriodDays` when the [HIPAA configuration applies to your sessions](/docs/en/hipaa-setup#check-how-developers-sign-in-and-connect). |
| `stats-cache.json` | Aggregated token and cost counts shown by `/usage` |
| `remote-settings.json` | Cached copy of [server-managed settings](/docs/en/server-managed-settings) for your organization, or `{}` when your organization has configured none. Only present when the session [fetches them](/docs/en/server-managed-settings#platform-availability). Claude Code checks for updates at startup and hourly during a session. Claude Code deletes it when you log out. |
| `remote-settings-consent.json` | Per-organization or per-gateway hash of the server-managed settings that need approval, such as hooks, that you [approved](/docs/en/server-managed-settings#approval-memory) or Claude Code [applied without asking](/docs/en/server-managed-settings#security-approval-dialogs) |
| `cache/changelog.md` | Cached copy of the Claude Code changelog, shown by `/release-notes`. Refreshed in the background. |
| `policy-limits.json` | Cached feature policy settings for your organization. Only present for some account types. Refreshed automatically. A `policy-limits.json.stamp.json` sidecar records which account or API key the cache belongs to. Claude Code deletes both files when you log out. |

#### State files to keep

Depending on which features you use, `~/.claude/` also holds files that the tables under [Application data](#application-data) don't list. Of those, caches and lock files are safe to delete. Keep these state files:

* `.credentials.json`: your [login credentials](/docs/en/authentication#credential-management)
* `agent-memory/`: [subagent memory](/docs/en/sub-agents#enable-persistent-memory)
* `jobs/` and `daemon/`: [background session](/docs/en/agent-view#where-state-is-stored) state

### Plaintext storage

Transcripts and history are not encrypted at rest. OS file permissions are the only protection. If a tool reads a `.env` file or a command prints a credential, that value is written to `projects/<project>/<session>.jsonl`. You can reduce exposure in the following ways:

* Lower `cleanupPeriodDays` to shorten how long Claude Code keeps transcripts
* To give transcripts from Claude Desktop's Code tab an age limit too, see the [`desktopSessionCleanupPeriodDays`](/docs/en/settings-reference#desktopsessioncleanupperioddays) setting and its version requirement
* Skip writing transcripts with one of these options. With any of them, some session files are still saved to disk, such as [debug logs](#cleaned-up-automatically) while debug logging is on.
  * **Interactive, `-p`, or Agent SDK session**: set the [`CLAUDE_CODE_SKIP_PROMPT_HISTORY`](/docs/en/env-vars) environment variable, which also skips prompt history
  * **`-p` session**: pass the `--no-session-persistence` flag
  * **TypeScript Agent SDK**: set the `persistSession` option to `false`
* Use [permission rules](/docs/en/permissions) to deny reads of credential files

### Clear local data

Run `claude purge` to delete the state Claude Code holds for one project. It deletes:

* Transcripts and auto memory under `projects/`
* Per-session `tasks/`, `debug/`, and `file-history/` entries
* Matching prompt lines in `history.jsonl`
* The project's entry in `~/.claude.json`

Images you pasted or attached in the project's sessions and each session's [scratchpad](#session-scratchpad-directory) are in Claude Code's [temp directory](#session-scratchpad-directory), so the purge doesn't remove them. The [retention sweep](#cleaned-up-automatically) deletes the images once they're older than `cleanupPeriodDays`.

The command prints the full deletion plan and asks for confirmation before removing anything.

Before v2.1.288, the command was `claude project purge`.

The examples below use `~/work/my-repo` as a placeholder. Replace it with the path to your project. If no state matches the path, the command prints an error and exits with status 1.

Preview the plan without deleting anything:

```bash theme={null}
claude purge ~/work/my-repo --dry-run
```

The plan lists each matching item and why it is included:

```text theme={null}
Purge plan for /home/user/work/my-repo:

  dir:    /home/user/.claude/projects/-home-user-work-my-repo
           project transcripts (.jsonl) and memory/
  config: projects["/home/user/work/my-repo"]
           project entry in ~/.claude.json (trust, history, MCP servers)
  filter: /home/user/.claude/history.jsonl
           12 prompt(s) typed in this project

shell-snapshots/ are not project-scoped and will not be touched
backups/ may still contain this project entry in old .claude.json snapshots (/home/user/.claude/backups)
Dry run: 3 item(s) would be deleted.
```

Delete with a single confirmation prompt:

```bash theme={null}
claude purge ~/work/my-repo
```

The command prints the same plan, then asks `Delete 3 item(s) for /home/user/work/my-repo from this computer? This can't be undone. [y/N]` and deletes only if you answer `y`.

Omit the path to pick a project from an interactive list.

Skip the confirmation prompt for use in scripts:

```bash theme={null}
claude purge ~/work/my-repo --yes
```

Other options:

* Pass `--all` instead of a path to purge state for every project at once, which deletes `history.jsonl` outright rather than filtering it.
* Pass `-i` to step through the deletion plan one item at a time.

The command leaves `shell-snapshots/` and `backups/` alone because those are not project-scoped, and warns about them in the plan output. If anyone ran [`/heapdump`](/docs/en/troubleshooting#high-cpu-or-memory-usage) on the machine, delete the `.heapsnapshot` files it wrote too. A heap snapshot can contain the full conversation and any credentials the process held, and neither the retention sweep nor the purge touches it.

You can also delete any of the application-data paths above yourself, apart from the [state files to keep](#state-files-to-keep).

| Delete | You lose |
| - | - |
| `~/.claude/projects/` | Resume, continue, and rewind for past sessions, and auto memory for every project |
| `~/.claude/history.jsonl` | Up-arrow prompt recall, `Ctrl+R` history search, and `!` shell-command completion |
| `~/.claude/paste-cache/` | Pasted text in recalled prompts; see [paste large content](/docs/en/terminal-config#paste-large-content) |
| `~/.claude/uploads/` | Attachments that past [Remote Control](/docs/en/remote-control) sessions refer to by path |
| `~/.claude/file-history/` | Checkpoint restore for past sessions, and any `.env` copies from removed worktrees |
| `~/.claude/stats-cache.json` | Historical totals shown by `/usage` |
| `~/.claude/usage-data/` | Past [`/insights`](/docs/en/costs#analyze-your-usage-patterns) reports and the cached analysis data used to build them |
| `~/.claude/feedback-bundles/` | Feedback and bug-report archives you haven't yet sent to your Anthropic account team |
| `~/.claude/feedback/drafts/` | [Claude-drafted feedback](/docs/en/tools-reference#sendfeedback-tool-behavior) you haven't sent |
| `~/.claude/remote-settings.json` | The [cached copy of your organization's server-managed settings](/docs/en/server-managed-settings#fetch-and-caching-behavior). Re-fetched the next time Claude Code starts. |
| `~/.claude/cache/changelog.md` | Nothing. Refreshed in the background. |
| `~/.claude/policy-limits.json` | Nothing. Refreshed automatically. |
| `~/.claude/tasks/` | Your [task lists](/docs/en/interactive-mode#task-list), including any still in use |
| `~/.claude/skills/.trash/`, `~/.claude/plugins/.trash/` | The chance to recover [synced skills](/docs/en/skills#how-synced-skills-behave) and [synced plugins](/docs/en/plugins/loading#synced-plugins) that Claude Code removed |
| `~/.claude/plugins/installed_plugins.set-aside.<date>.<hash>.json`, `~/.claude/plugins/installed_plugins.unreadable.<date>.<hash>.kept` | The copies of plugin install records that Claude Code dropped or couldn't read. Nothing reads them back |
| `~/.claude/session-env/` | The environment variables that hooks saved for each session through [`CLAUDE_ENV_FILE`](/docs/en/hooks#persist-environment-variables) |
| `~/.claude/debug/`, `~/.claude/plans/`, `~/.claude/shell-snapshots/` | Nothing user-facing |
| `~/.claude/backups/` | The earlier copies you can [restore `~/.claude.json` from](/docs/en/errors#configuration-error-in-claude-json) |
| `~/.claude/todos/`, `~/.claude/statsig/`, `~/.claude/logs/`, `~/.claude/image-cache/` | Nothing. Legacy directories not written by current versions. |

Don't delete `~/.claude.json`, `~/.claude/settings.json`, or `~/.claude/plugins/`: those hold your account details, preferences, and installed plugins.

#### Finish a failed `claude purge`

If `claude purge` prints `Couldn't delete`, fix the cause or follow the instructions shown for each listed item. Then run the same command again, adding the project's path if you picked the project from the interactive list.

If the failed purge ran on a version before v2.1.339, also manually delete any paths in its `Couldn't delete` list that are inside `~/.claude/projects/`, `~/.claude/tasks/`, `~/.claude/debug/`, or `~/.claude/file-history/`.

## Related resources

* [Manage Claude's memory](/docs/en/memory): write and organize CLAUDE.md, rules, and auto memory
* [Configure settings](/docs/en/settings): set permissions, hooks, environment variables, and model defaults
* [Create skills](/docs/en/skills): build reusable prompts and workflows
* [Configure subagents](/docs/en/sub-agents): define specialized agents with their own context