# Let Claude coordinate ongoing work with Projects
Source: https://code.claude.com/docs/en/claude-projects

Hand Claude a stream of related tasks in one conversation and let it run them as parallel cloud sessions that share repositories, instructions, and memory.

> [!NOTE]
>
> Projects are in public beta on Pro, Max, Ultra, Team, and Enterprise plans. Look for the **Projects** item in the sidebar at [claude.ai/code](https://claude.ai/code) or in the Code tab of the [desktop app](/docs/en/desktop). If you don't see it there, check the **More** menu or the tabs in **Your library**.
>
> * **Pro, Max, and Ultra**: if you don't see the **Projects** item, Anthropic might not have turned Projects on for your account.
> * **Team and Enterprise**: if you don't see the **Projects** item, ask an [Owner](/docs/en/server-managed-settings#access-control) to [turn Projects on](#turn-projects-on-for-your-organization). If you see "Project coordinator is off for your organization" or "Projects aren't available to you right now", do the same. If you're on a custom role, ask the Owner to check [the permissions your role needs](#give-custom-roles-access-to-projects).
> * **Enterprise Standard and Chat seats**: select **Projects** in the sidebar at [claude.ai](https://claude.ai). Your seat doesn't include Claude Code, so the Code tab isn't available to you.
>
> To run work in parallel without Projects, see [Run agents in parallel](/docs/en/agents).

A project is one ongoing conversation where Claude coordinates a stream of related work for you. You tell it what needs doing and it starts a thread for each task.

Threads run in parallel, and you can check on them and steer them from your phone. Each one is a [cloud session](/docs/en/claude-code-on-the-web) unless you let Claude [run it on your computer](#run-a-thread-on-your-own-computer). Cloud threads keep going after you close your laptop.

## What you can do with a project

If you already know the work you want a project to run, go straight to [Create a project](#create-a-project).

With a project, you send work to Claude as it comes up and check back on the results:

* **Send work to one place**: paste a bug report, a stack trace, or a list of tasks into the project conversation whenever one comes up. Claude starts a thread for each piece of work or passes it to the thread already working in that area, and answers quick questions in place.
* **Set context once**: every new thread starts with the project's instructions, so a rule you state once, such as which branch to target, reaches all of them.
* **Walk away and come back to finished work**: the [Overview pane](#see-what-needs-you-in-overview) shows which threads finished, which pull requests are ready for review, and which thread is waiting for your answer.

[Classic projects](#classic-projects) are the earlier kind of project in claude.ai chat and Cowork. They group conversations and reference files but have no threads.

## When to use a project

A project is worth creating when the work has a goal that outlasts one session and keeps producing tasks. These kinds of work suit a project well:

* **One goal across many repositories**: "Bring every service up to the new lint config." Claude can run a thread per repository, each with its own pull request, and the [Overview pane](#see-what-needs-you-in-overview) shows which ones are ready for review.
* **An area you keep feeding**: the bugs, stack traces, and review requests for one service, pasted into the conversation as they reach you. A pitfall you tell Claude to remember after one fix is in [project memory](#give-a-project-standing-context) for the next.
* **A build or migration bigger than a session**: "Build what `docs/spec.md` describes" or "Move the app off the deprecated ORM." The work splits into threads that each take a part, decisions you ask Claude to remember early on reach the later cloud threads, and the spec changes and bugs you find during the build go into the same conversation.
* **Work that isn't code**: a folder of contracts or a support-ticket export you keep coming back to with new questions, such as "find the ten most common integration mistakes in these tickets." Upload the documents instead of adding a repository, and threads deliver each write-up as a file in the project's [**Context** tab](#see-what-needs-you-in-overview).

In any of them you can send a batch of tasks, tell Claude to start without asking you to confirm, and walk away. When you're back, you can find the threads that need you under [**Waiting on you**](#see-what-needs-you-in-overview). You can also ask Claude to put part of the work on a schedule as a [cloud scheduled task](/docs/en/routines). If one of these is your situation, [create a project](#create-a-project).

### When something else fits better

Use something other than a project in these cases:

* **One task that fits in a session**: "Fix the flaky login test." Start a [cloud session](/docs/en/claude-code-on-the-web) yourself.
* **Work where every task needs your machine**: a local database, a device emulator, or an API behind your VPN. Use a local session, or [agent view](/docs/en/agent-view) to run several at once. If the work only needs local files, upload them to the project instead.
* **One task that repeats on a schedule with no conversation around it**: "Post a dependency report every Monday." Create a [cloud scheduled task](/docs/en/routines) on its own.
* **Several people giving Claude work and steering it together in a Slack channel**: see [Claude Tag](https://claude.com/docs/claude-tag/overview).

For the occasional task that needs a local database or tool, stay in the project and ask Claude to [run that task's thread on your computer](#run-a-thread-on-your-own-computer).

A project uses your plan faster than a single session does. [Usage and cost](#usage-and-cost) covers what draws on your plan and how to keep it down.

## How a project is organized

A project is one coordinating conversation with Claude plus the threads it starts to do the work. These are its parts:

* **The project conversation**: one long-running session where Claude acts as the Project coordinator. In that role, Claude takes what you send, decides what becomes a thread, and keeps track of every thread it started. It sees what threads report back, not every step they take.
* **Threads**: the workers. Each is a separate session with its own context window that does one piece of work and reports back to the conversation when it finishes. A cloud thread works on its own branch and opens a pull request when the work calls for one.
* **What a cloud thread starts with**:
  * The project's repositories and files, plus its [instructions and memory](#give-a-project-standing-context)
  * The `CLAUDE.md` in [each of the project's repositories](#what-threads-pick-up-from-your-repositories), but not the repositories' `.mcp.json` servers or `.claude/settings.json` hooks, permission rules, and `env`
  * The [connectors](#get-skills-plugins-connectors-and-tools-into-threads) on your claude.ai account that its environment's [network access](/docs/en/cloud-environments#network-access) allows
  * A [cloud environment](#choose-an-environment-for-threads) that sets its network access, environment variables, network secrets, and installed tools
* **The Overview pane**: where you [see all the threads at once](#see-what-needs-you-in-overview) and which of them need you.

Cloud threads don't pick up anything from the Claude Code setup on your own machine. [Get skills, plugins, connectors, and tools into threads](#get-skills-plugins-connectors-and-tools-into-threads) covers how to give them what they'd otherwise be missing.

Here is how those parts connect, from you through the conversation to the threads doing the work, with Overview tracking their state:

![Diagram of a project. You write in the project conversation, where Claude answers or starts a thread. Each cloud thread works on its own branch and pull request. The Overview pane lists threads by state, such as ready for review, waiting on you, and working.](https://mintcdn.com/claude-code/e8CLbxM17eD7cAiv/images/claude-projects-overview.svg?fit=max\&auto=format\&n=e8CLbxM17eD7cAiv\&q=85\&s=dbf446f69f0bbdb9961d21af207cb93b)

## Create a project

You create and use projects at [claude.ai/code](https://claude.ai/code), in the Code tab of the desktop app, or in the Claude mobile app for [iOS](https://apps.apple.com/us/app/claude-by-anthropic/id6473753684) and [Android](https://play.google.com/store/apps/details?id=com.anthropic.claude). In the browser and the desktop app, you can start a project in these ways:

* **From scratch**, when you know the stream of work you want Claude to run: open the **New project** dialog and name it. [Start a new project from scratch](#start-a-new-project-from-scratch) walks through the dialog.
* **From a cloud session that's already doing the work**: [bring the session's work into a project](#start-from-an-existing-cloud-session).

[Check the prerequisites](#check-the-prerequisites) first.

### Prerequisites

Before you create a project, check your plan, your GitHub setup, and what the work needs to reach:

* **Plan**: you're on a Pro, Max, Ultra, or Team plan, or you have an Enterprise seat other than **Lite**. Then check that you see a **New project** or **New** button:
  * **Pro, Max, and Ultra**: open [claude.ai/code/projects/browse](https://claude.ai/code/projects/browse) in a browser and look for the button. If you see "Page not found", Anthropic might not have turned Projects on for your account.
  * **Team and Enterprise**: [Projects must be on for your organization](#turn-projects-on-for-your-organization). On the **Projects** page in claude.ai chat or Cowork, a **New project** button isn't a sign that Projects are on, because it also creates [classic projects](#classic-projects). To check, open [claude.ai/code/projects/browse](https://claude.ai/code/projects/browse) in a browser. That page opens on Enterprise **Standard** and **Chat** seats too. If you don't see the **New project** button there, ask an Owner.
* **GitHub, if the project will work on code**: your code is on github.com rather than GitHub Enterprise Server, GitLab, or Bitbucket. Your connected GitHub account has push access to the repository, and the Claude GitHub App is installed on it. [Set up GitHub access](#set-up-github-access) has the steps.
* **Network access, secrets, and tools**: for cloud threads, these come from the project's [cloud environment](#choose-an-environment-for-threads). The default environment already reaches [common package registries](/docs/en/cloud-environments#default-allowed-domains), so check this only if the work needs other domains, a secret, or a tool that isn't preinstalled. If the work needs an MCP server, check that it shows as connected in your [claude.ai connectors](https://claude.ai/customize/connectors).

### Start a new project from scratch

Starting a project from scratch means opening the **New project** dialog, naming the stream of work, and optionally giving it a goal and the repositories and files it works on.

**1. Open Projects**

In a browser, go to [claude.ai/code/projects/browse](https://claude.ai/code/projects/browse). In the Code tab of the desktop app, select **Projects** in the left sidebar, in its **More** menu, or in the tabs of **Your library**.

On that page, select **New project** or **New**.

**2. Fill in the New project dialog**

Scope the project to one stream of work you'll keep adding to, such as everything it takes to keep one API under its latency target. [When to use a project](#when-to-use-a-project) has more examples. Then fill in the dialog's fields:

* **Name**: how the project appears in the **Projects** list.
* **What do you want to work on?** (optional): one line that becomes the project's goal, such as "Hold p95 API latency under 200 ms". Claude in the conversation works toward it. You can add a goal later in **Project settings > Memory**.
* **Context** (optional): the GitHub repositories this project works on, plus any files, folders, or Google Drive folders threads should read. Click **+** for each. Add the repositories most tasks need rather than every one the work might touch; [Decide which repositories to add](#decide-which-repositories-to-add) covers the choice, and you can add more later in **Project settings > Environment**.
* **Project coordinator**: if you see this toggle, leave it on. If you turn it off, you create a [classic project](#classic-projects).

Standing rules for how threads should work go in [project instructions](#give-a-project-standing-context), which you set after the project exists.

**3. Create the project**

Click **Create project**. The project's conversation opens with a message box at the bottom, where you describe work for Claude.

On your first project, Claude takes a turn of its own as soon as the project is created, unless you send a message first. That turn uses your plan. In it, Claude may:

* Start one thread that explores the repository and proposes next steps, if the project has a repository it can read.
* Post **Setup recommendations**: repositories to add and scheduled tasks to create. Each recommended repository and scheduled task is on by default. Turn off the ones you don't want, then click **Update setup** to add the rest, or ignore the recommendations and describe work yourself.

The project is now in the sidebar, and its conversation is open. [Your first batch](#your-first-batch) covers what to set up before you send it work.

### Start from an existing session

On Team and Enterprise plans, you don't see a **Continue in project** option in a session's sidebar menu. On a Team plan, use [**Move to project**](#move-into-a-project) for a cloud session instead. On an Enterprise plan, [bring the session's work into a project yourself](#bring-work-into-a-project-yourself).

To bring a session's work into a project, look for the **Continue in project** or **Move to project** option in the session's sidebar menu or its **Move** submenu. If you see the **Move to project** option for a cloud session, [move the session into a project](#move-into-a-project).

If you see the **Continue in project** option for a session you started yourself, choose it, then pick from its submenu:

* Choose **Continue as new project** to create a new project from the session. The project opens, and Claude reads the session and posts **Setup recommendations** in the project conversation for you to confirm. The original session stays in your session list. If it was in the middle of a turn it keeps running, so stop it yourself if you don't want both working at once.
* Choose one of your existing projects to bring the session's work into that project. That project opens, and a message sent on your behalf asks Claude to read the session and pick up where it left off. The original session stays in your session list, unchanged.

To get the **Continue in project** option for a session on your own machine, connect it through [Remote Control](/docs/en/remote-control#start-a-remote-control-session). From a project, Claude can't read the transcript of a session that connected while the [**Require trusted devices**](/docs/en/remote-control#trusted-devices) setting was on for your account. If that setting is off:

1. If the session isn't connected yet, run `/remote-control` in it. If it connected while that setting was on, disconnect it and connect it again first.
2. In a browser, find the session's row in the sidebar at [claude.ai/code](https://claude.ai/code), open its menu, and pick from the **Move > Continue in project** submenu.

#### Bring a session's work into a project yourself

If you don't see the **Continue in project** or **Move to project** option for a session, [start a project from scratch](#start-a-new-project-from-scratch) or open an existing one. Then either describe the session's work in the project conversation, or push the session's branch, add its repository to the project, and tell Claude the branch name.

Do the same for a session on your own machine if you don't see the **Move to project** option and one of these applies:

* The [**Require trusted devices**](/docs/en/remote-control#trusted-devices) setting is on for your account.
* You don't use Remote Control.

### Move a chat or cloud session into a project

You can move a claude.ai chat or a cloud session into a project, where it continues as a thread. Open the chat's or session's menu, choose **Move to project**, pick a project, and confirm if you're asked to. **Move to project** is available on Pro, Max, Ultra, and Team plans if you have Projects. It isn't available on Enterprise plans.

If you don't see the **Move to project** option in a cloud session's sidebar menu, check the **Move** submenu. To move the session into a new project, choose **Move to project**, type a name for the project, select **Create**, and confirm.

#### Find or delete a moved chat or session

When you use the **Move to project** option on a chat or [cloud session](/docs/en/claude-code-on-the-web), a new thread in the project starts from a copy and the original is archived:

* **A chat**: the thread includes the chat's messages and files. You find the original under **Archived** in your chats list, where you can delete it but can't unarchive it.
* **A cloud session**: the thread includes the session's messages and the files you attached, but not work that Claude hasn't pushed to the repository. You find the original with your [archived sessions](/docs/en/claude-code-on-the-web#find-an-archived-session), where you can delete or unarchive it.

> [!WARNING]
>
> The archived original is deleted automatically, 14 days after the move at the earliest, and the thread stays in the project. Some originals aren't deleted automatically, including anything you moved before you first saw a 14-day notice in the move dialog.
>
> You can't stop the 14-day deletion for a chat. To keep a cloud session, unarchive the original within 14 days of the move.

If you delete the project, or choose **Delete** in the thread's menu, the archived chat or cloud session is usually deleted too. If it's still in your archive, delete it there. If you delete only the original, the thread and its files stay in the project.

If you delete the thread, the project conversation and other threads keep what Claude already read from it.

#### Move a local session from the desktop app

To move a local session into a project as a thread, use the session's menu in the desktop app. If the session has a worktree, first see [Keep uncommitted changes when a session is archived](/docs/en/desktop#keep-uncommitted-changes-when-a-session-is-archived). Then open the menu and choose the **Move to project** option if you see it there or in the **Move** submenu.

When you move a local session, the app copies part of it and archives the original:

* **What moves**: your messages, including anything you pasted, Claude's replies, and details such as the session's title, folder path, remote host, and tool names. Files that you attached can move too, apart from code and text files in the session's folder. The app also sends the repository's address and any remote host name to Anthropic when you open the menu and when you move the session.
* **What doesn't move**: tool output and the folder's code and text files. To bring your code, [push the branch and add the repository](#bring-work-into-a-project-yourself) before you move the session. After the move, tell Claude the branch name.
* **The original session**: the app archives it, but can leave it open if part of it couldn't be moved. Deleting the thread or project doesn't delete it.

### Set up GitHub access

Most GitHub setup happens once, not per project. You connect your GitHub account to Claude once, and the Claude GitHub App is installed once per repository, or once for a whole GitHub organization if you give it all repositories. You come back to these steps when you add a repository the Claude GitHub App doesn't cover yet or one in a GitHub organization that enforces SSO.

**1. Connect your GitHub account**

If you haven't used claude.ai/code before, your first visit walks you through connecting GitHub; see [Connect GitHub](/docs/en/web-quickstart#connect-github). Otherwise use one of the [GitHub authentication options](/docs/en/claude-code-on-the-web#github-authentication-options).

**2. Install the Claude GitHub App on the project's repositories**

Install the [Claude GitHub App](https://github.com/apps/claude) and grant it the repositories the project will use. On a repository owned by a GitHub organization, only an organization owner can complete the install; if you aren't one, GitHub sends the owner an install request and the project can't use the repository until they approve it.

**3. Authorize SSO for organizations that enforce it**

If a GitHub organization enforces SAML SSO, [sign in to it with SSO on GitHub](https://docs.github.com/en/enterprise-cloud@latest/apps/using-github-apps/saml-and-github-apps), then reconnect GitHub. Until you do, that organization's private repositories don't appear in the **New project** dialog or **Project settings > Environment**.

When one of these steps is incomplete, the **New project** dialog and the project page name the missing step and link to where you finish it. Finish the step there, then click **Check again** if the dialog offers it. If a repository is still missing from the list afterward, open the Claude GitHub App's installation on GitHub, at [github.com/settings/installations](https://github.com/settings/installations) for a personal account, and confirm the repository is listed under **Repository access**. For the error messages a thread or the project reports when access is still wrong, see [Repository access errors](#repository-access-errors).

## Work in a project

Give Claude work through the project conversation: tasks one at a time or several at once, plus updates and loose thoughts as they come up. Claude routes each message, and threads do the work and report back.

### Your first batch

Before you send a new project a batch of work, set it up so the first threads come back the way you want:

1. [Write project instructions](#write-project-instructions): the brief every thread starts from, such as which branch to target, how a thread checks its work, and what needs your go-ahead.
2. Send one small piece of the real work, or start one of the threads Claude suggested if it offered any, and open the thread when it finishes to see how it reports back and what it did on its branch. If it assumed something wrong or couldn't reach what it needed, [Threads guessed or stalled instead of asking](#threads-guessed-or-stalled-instead-of-asking) covers where to fix that.
3. Check the model and effort for new threads in the **Threads** setting in **Project settings > General**. To use a different model for one task or thread, see [Choose models and let Claude manage context](#choose-models-and-let-claude-manage-context).
4. Ask Claude to [propose threads before starting them and to run a few at a time](#tune-how-claude-runs-a-project), and drop those limits once a few threads come back the way you want.

### Send work and read results

Claude decides where each message you send in the conversation goes:

* A quick question usually gets an answer in the conversation.
* New work goes to a new thread or to a thread already working in that area, and Claude tells you which. Each new thread shows up in the conversation, and you click it to open the thread.
* Several unrelated tasks in one message become separate threads.

If Claude routes something differently than you wanted, say so. [Tune how Claude runs a project](#tune-how-claude-runs-a-project) lists things you can tell it, such as reusing an existing thread for follow-ups or answering in place instead of starting a thread.

A thread's full results stay in the thread, so open the thread to read them. Files a thread produced are also in the project's [**Context** tab](#see-what-needs-you-in-overview).

Sometimes Claude proposes threads instead of starting them, in a **Suggested threads** list. Click the arrow on a suggestion to start that thread. When several are listed, a button under the list starts all of them.

### Review a thread's pull request

When a cloud thread changes code, this is what it does unless you tell it otherwise:

* **Branch**: works on a new branch, started from the repository's default branch.
* **Pull request**: opens one when you ask, and can open one on its own for a bug fix or another concrete change.
* **After it opens**: watches the pull request with [auto-fix](/docs/en/claude-code-on-the-web#auto-fix-pull-requests) turned on, whether or not auto-fix is on for your other cloud sessions. It pushes fixes when CI fails, addresses review comments, and replies in the thread when checks pass and the pull request is ready for you.

To change when threads open pull requests, for example only when you ask, or which branch they start from, say so in the task or in [project instructions](#write-project-instructions).

### See what needs you in Overview

The Overview pane beside the conversation tracks the project's threads. It's already open the first time you open a new project. To reopen it after you close it, click the side panel button at the top right of the project. While the pane is closed, the button shows a dot when a thread is waiting on you.

In the desktop app, a notification appears by default when Claude posts in the conversation, a thread hits an error, or a thread needs your input. None appears while you're viewing the project. To also get one each time a thread finishes a turn, or to turn them off for a project, choose **Notifications** in the project's sidebar menu. In a browser, check the dot on that side panel button.

The pane's **Threads** tab groups threads by state:

| Group | What's in it |
| :- | :- |
| **Ready for review** | Threads whose pull request is open and awaiting review |
| **Waiting on you** | Threads that need your reply or approval, or that failed |
| **Working** | Threads still running |
| **Landing** | Threads whose pull request is queued to merge, or approved with auto-merge on |
| **Idle** | Threads that finished and aren't waiting on anything |
| **Resolved** | Threads marked done: by you from the thread's menu, by Claude once you've taken the last step, such as merging its pull request, or automatically after a week with no activity. You can reopen one from the same menu |

Open the project's files and scheduled tasks in the pane:

* **Context**: the files and folders you added and the files that threads produced. Click the **Context** tab beside **Threads**.
* **Scheduled tasks**: the [cloud scheduled tasks](/docs/en/routines) Claude set up from this project. Select it from the **+** after the tabs.

### Get project notifications on your phone

To be notified when one of your project's [threads](#how-a-project-is-organized) asks you a question, open **Settings > Notifications** in the [Claude mobile app](/docs/en/mobile) and turn on the **Projects** setting.

If no notification arrives, try the following:

* Turn the **Projects** notification setting off and on again
* In the project's **Project settings > Notifications** at [claude.ai/code](https://claude.ai/code), set **Phone and web** to **Only when I'm needed**
* To be notified of new questions, switch to another browser tab or app on your computer, because your phone might not be notified while you're using the project there

### Open a thread when you need control

Click a thread in the conversation or its row in the **Threads** tab to open the thread in the Overview pane. From there you can:

* Read Claude's messages and see what the thread is working on now.
* Steer the task by writing in the thread's own message box. A message there goes straight to that thread, while a follow-up in the project conversation reaches it only when Claude matches the follow-up to that thread.
* Answer a permission prompt the thread is waiting on.
* Interrupt the thread with **Stop**, which replaces the send button while the thread is working.

### Choose models and let Claude manage context

Set the model and [effort level](/docs/en/model-config#adjust-effort-level) for new threads, and the model for the project conversation, in **Project settings > General**:

* **Threads**: the model and effort for new threads. To use a different model for one task, ask for it in the task; for a thread already running, use that thread's model picker.
* **Coordinator**: the model for Claude in the project conversation.

Threads [compact](/docs/en/glossary#compaction) automatically, and the conversation works from recent messages, recent threads, and project memory rather than its full history. Put anything Claude should remember in [project memory](#give-a-project-standing-context). If one thread outgrows its context, it shows [Claude ran out of context on this turn](#context-limit).

### Tune how Claude runs a project

Tell Claude in the conversation how many threads to run at once, when to post updates, and when to open pull requests. If Claude is coordinating in a way you don't want, say so. For example, you can say:

* "Propose threads and wait for my go-ahead before starting them" or "Start these now without asking me to confirm"
* "Run at most two threads at a time" or "Reuse an existing thread for follow-ups in the same area"
* "Post shorter updates" or "Only post when something finishes or is blocked"
* "Give me a status update on every thread"
* "Do this task with a smaller model"
* "Don't open a pull request until I've seen the plan"
* "Tell me what's wrong in these repositories and don't fix anything yet", when you want to go through the findings before any of them becomes a thread
* "Answer that here instead of starting a thread", when Claude starts a thread for something you meant as a quick question

Claude saves preferences like these to [project memory](#give-a-project-standing-context) on its own and follows them in later cloud threads. They're instructions Claude keeps to, not enforced settings, so a thread limit you give this way isn't a hard cap. Add one to project instructions when you want it worded exactly and applied to every thread from the start.

### Unblock a thread waiting on approval

When a thread needs your approval, the prompt is inside that thread and the thread waits until you answer it. If you tell Claude in the project conversation to proceed, the thread keeps waiting.

Threads run in [auto mode](/docs/en/permission-modes#eliminate-prompts-with-auto-mode) when it's available, so most tool calls run without asking you. Cloud threads don't read [permission rules](/docs/en/permissions) from a repository's `.claude/settings.json`, so you rely on auto mode and on the approvals you give.

### Run a thread on your own computer

Some tasks need something only your computer has, such as a local database, a device emulator, or an API behind your VPN. For a task like that, ask Claude to run its thread on your computer. When Claude starts it as a [Remote Control](/docs/en/remote-control) session, that thread is a Claude Code session in a folder on your computer.

Compared with a cloud thread, a thread that runs through Remote Control:

* Works with the files, tools, MCP servers, and Claude Code settings on that machine, including its hooks and permission rules, instead of the project's cloud environment
* Can [run your app in the iOS Simulator pane](/docs/en/desktop-ios-simulator#test-your-ios-app-from-projects). To use the simulator pane, turn on Remote Control from the Claude desktop app on a Mac.
* Starts with the project's instructions, but not with its memory files loaded
* Runs only while that computer is awake with Remote Control turned on

On Team and Enterprise plans, [Remote Control must be on for the organization](/docs/en/remote-control#requirements), and an [Owner](/docs/en/server-managed-settings#access-control) turns it on.

**1. Connect the folder**

On the computer that has the folder the task needs, make it available through Remote Control in one of two ways. Both need Claude Code v2.1.302 or later on that computer.

* **In the Claude desktop app**: set the [Remote Control dropdown](/docs/en/desktop#choose-what-remote-control-does) to **Continue and start new sessions** or **Only start new sessions**. Add the folder to the **Folders** list in the app's settings. Threads can run on this computer while the app is open. If you don't see the dropdown, connect from a terminal instead.
* **In a terminal**: run `claude remote-control` in the folder and leave it running. In a git repository, add `--spawn worktree` to give each thread there its own [worktree](/docs/en/worktrees) instead of the folder itself.

**2. Ask for the task**

In the project conversation, choose **Work locally** from the **+** menu, or **Work in a local folder** in the desktop app, and write what you want done. Saying in the message that the task should run on your computer works too.

**3. Allow the folder if Claude asks**

For a folder outside **Folders Claude can use without asking** in **Project settings > Environment**, Claude answers with an **Allow Claude to work in a folder on your computer** card. If the card lists several folders, pick one.

Two threads working in one folder at the same time can overwrite each other's changes. If the folder is a git repository, you can turn on **Worktree** in the folder's options to give this thread its own worktree instead. Then click **Allow once** on the card.

The thread runs in [auto mode](/docs/en/permission-modes#eliminate-prompts-with-auto-mode), so Claude runs commands and edits files in that folder without asking you each time. If auto mode is unavailable or turned off in that computer's Claude Code, the thread runs without it, and any permission prompt it raises waits for your answer in the thread, as [Unblock a thread waiting on approval](#unblock-a-thread-waiting-on-approval) describes.

To run the thread in another mode, start `claude remote-control` with [`--settings`](/docs/en/remote-control#start-a-remote-control-session) and a file that sets [`disableAutoMode`](/docs/en/settings-reference#disableautomode) to `"disable"`. Then [`permissions.defaultMode`](/docs/en/permission-modes#start-in-a-different-mode), in that file or in that computer's settings, can pick another mode, such as `default`, `plan`, or `dontAsk`.

While the thread runs, a laptop icon in its header shows whether your computer is connected. Click it to see which folder the thread is using or to turn the connection off. The thread pauses while that computer is asleep, and stops if the desktop app or `claude remote-control` quits.

* **To get the thread going again**: see [Lost contact with your folder](#lost-contact-with-your-folder)
* **To keep the computer from sleeping on its own**: in the desktop app, set the **Keep computer awake for Claude Code** dropdown to **While Remote Control is on** in **Settings > Code** or **Settings > Claude Code**

### Message another project

Claude in one project can message Claude in another of your projects, to pass on a decision, ask a question, or hand over work. Messages between projects are available on Pro, Max, and Ultra plans. On Team and Enterprise plans, an [Owner](/docs/en/server-managed-settings#access-control) first needs to turn on the **Messages between projects** setting at [**Organization settings > Projects**](https://claude.ai/admin-settings/projects).

In the project conversation, say what to send and name the project it goes to. For example:

* "Tell my Payments API project that the v2 endpoint is live"
* "Ask my Docs site project which pages still mention the old endpoint"
* "Send this stack trace to my Mobile app project and ask for a fix"

The first time you message a project, Claude shows you the message and asks before sending it:

* **Allow once**: sends this message
* **Always allow**: sends this message and lets the two projects message each other from then on.
* **Deny**: doesn't send the message

If Claude in the other project replies, the reply appears in the conversation you sent the message from.

#### Stop messages between projects

At claude.ai/code or in the desktop app, open **Project settings > General** and turn off **Let this project and other projects message each other**. This also clears the project's **Always allow** choices for messages.

### Let Claude read another project

If you turn on access to one of your projects, Claude in all your other projects can read its [project conversation](#how-a-project-is-organized), threads, files, and instructions. In some cases it can also read the [project memory](#give-a-project-standing-context). Claude can stop, rename, archive, or restore the project's threads too. Access is available on Pro, Max, and Ultra plans and is off for each project by default.

To have Claude read another project, name it in the project conversation and say what you need, such as "Check my Payments API project for how it handles retries". Claude then asks for access. If you select **Always allow**, you turn on that project's **Let Claude access this project from elsewhere** setting. Claude in all your other projects can then access that project until you turn the setting off.

#### Turn Claude's access to a project on or off

At claude.ai/code or in the desktop app, open **Project settings > General** in the project you want Claude to read, and turn **Let Claude access this project from elsewhere** on or off. When it's on, [Claude Duet](https://support.claude.com/en/articles/17631495-get-started-with-claude-duet) can access the project too.

If you allow access to a project in Claude Duet, Claude in your other projects can access it too, unless you turned that project's setting off.

#### Limit what Claude Duet's Access all my projects switch opens

If you turn on the **Access all my projects** switch in Claude Duet's settings, Claude in your projects can access your other projects. That includes projects whose **Let Claude access this project from elsewhere** setting shows as off because you haven't changed it or because you turned off access to them in Claude Duet. If you turn the switch off later, the projects it opened stay open.

To keep the switch from opening a project to your other projects, turn off that project's **Let Claude access this project from elsewhere** setting. If the setting already shows as off, turn it on and then off again. Claude Duet then loses access too.

## Give a project standing context

Project memory, project instructions, and the project's repositories, files, and environment carry context across threads. You set each one once.

| Context | What it carries | How you set it |
| :- | :- | :- |
| Project memory | Notes Claude keeps about the project, such as requirements, decisions, and pitfalls, stored as files | Ask Claude in the project conversation or any cloud thread to remember a requirement, a decision, or a pitfall, or to forget one. Read the files, or delete any except `MEMORY.md`, in **Project settings > Memory** |
| Project instructions | Text sent to each new thread and to Claude in the project conversation. [Write project instructions](#write-project-instructions) covers what to put in it | **Project settings > General > Project instructions**, or ask Claude to change the instructions |
| Repositories, files, and environment | The repositories every cloud thread clones, the folders and files it can read under `/mnt/project-files`, and the cloud environment it runs in | Repositories and environment in **Project settings > Environment**, or ask Claude in the conversation to add a repository to the project. [Files and folders](#add-files-and-folders) in the project's [**Context** tab](#see-what-needs-you-in-overview) |

> [!NOTE]
>
> Project memory is separate from the [auto memory](/docs/en/memory#auto-memory) of your local sessions.

Each cloud thread also reads the `CLAUDE.md` files in the project's repositories when it starts. Put instructions about a repository in its `CLAUDE.md`, and notes about the project in project memory.

For Claude to read and save project memory, memory must be on in claude.ai. If it's off:

1. Turn on memory in your [claude.ai settings](https://claude.ai/settings/capabilities?highlight=memory).
   * If you can't turn it on with a Team or Enterprise plan, ask an [Owner](/docs/en/server-managed-settings#access-control) to allow memory for [your organization](https://claude.ai/admin-settings/capabilities) or [your role](https://claude.ai/admin-settings/roles).
2. [Restart Claude](#claude-hasnt-responded).
3. Start a new thread.

### Write project instructions

Project instructions are the brief every new thread starts from. Click the gear in the project header to open **Project settings**, then go to **General > Project instructions**. A useful brief covers:

* What the project is for
* Where the work happens: which repositories, which branch to start from, how to name pull requests
* How a thread checks its own work before calling it done
* What to do when something it needs is missing
* What needs your go-ahead first

For example:

```text theme={null}
This project holds p95 latency for the payments API under 200 ms: profiling, query and caching fixes, and the dependency upgrades that come with them, in the payments-api repository.

- Branch from main and open one draft pull request per thread.
- Before you call work done, run `make test` and `make lint` and paste the summary lines in your final message.
- If you can't reach something you need, such as a repository, a secret, an API, or a connector, say exactly what's missing in your first message and stop. Don't substitute, mock, or guess.
- Don't merge, force-push, or change CI configuration without asking me in the thread.
```

Rules about one repository, such as its build commands, belong in that repository's `CLAUDE.md`, which every cloud thread reads when the repository is part of the project. Once work is underway, when you correct a thread, also tell Claude to remember the correction: it goes into [project memory](#give-a-project-standing-context) and later cloud threads start with it.

### Decide which repositories to add

Every cloud thread starts with the code and `CLAUDE.md` of the repositories you add to the project, but [not their `.mcp.json` servers or `.claude/settings.json` hooks, permission rules, and `env`](#what-threads-pick-up-from-your-repositories). Repositories you don't add are still within reach: a cloud thread can add one to itself when its task needs it. Most projects use both:

* **Add it to the project**, in the **New project** dialog, in **Project settings > Environment**, or by asking Claude in the conversation to add it to the project. Every cloud thread from then on clones it and starts with its `CLAUDE.md` loaded, whether or not the task touches it.
* **Leave it off and let threads add it when needed.** A cloud thread whose task needs a repository the project doesn't have can add it to itself, and a note in the thread says it was added to this thread only. The clone happens partway through the task, so that repository's `CLAUDE.md` wasn't there when the thread started. The next thread starts without it. A repository added this way needs the same [prerequisites](#check-the-prerequisites) as a project repository: the Claude GitHub App installed on it and push access from your GitHub account.

A project doesn't need a repository at all. Its cloud threads can still research, write documents, and write and run code in their own sandbox. They deliver files to the project's **Context** tab. Any of its cloud threads can still add a repository to itself when a task calls for one.

For a project that spans many repositories, such as one feature with server, web, mobile, and desktop code, add the one or two repositories nearly every task touches and name the others in [project instructions](#write-project-instructions) so Claude knows where the rest of the code lives. Cloud threads then start small and pull in the other repositories only for the tasks that need them.

### Add files and folders

To give threads files and folders to read, add them in the **New project** dialog's **Context** field, or afterward in the project's [**Context** tab](#see-what-needs-you-in-overview). These limits apply to what you add:

* **Files you upload at claude.ai/code or in the desktop app**: up to 1,000 files and 2 GB at a time, with a single file up to 480 MB.
* **Folders you upload**: hidden files and `node_modules` aren't added. A project holds up to 10 folders and Google Drive folders combined, and single files don't count toward that limit.
* **Changes after upload**: uploads are copies, so a change you make on your computer afterward doesn't reach the project until you upload the file again and choose **Replace** when asked about the existing name.

### What threads pick up from your repositories

Cloud threads can load each repository's skills, agents, and commands. A cloud thread starts with each repository's `CLAUDE.md` instructions, but not the repositories' `.mcp.json` servers or `.claude/settings.json` hooks, permission rules, and `env`.

| In each repository | In a cloud thread |
| :- | :- |
| `CLAUDE.md`, `.claude/CLAUDE.md`, and `.claude/rules/` at the repository root | Loaded from every repository when the thread starts. [Path-specific rules](/docs/en/memory#path-specific-rules) don't load at the start |
| Skills, agents, and commands under `.claude/` | Loaded from every repository, except in [threads that skip them](#threads-that-skip-repository-skills) |
| MCP servers in `.mcp.json` | Not loaded. Use the connectors on your claude.ai account instead, as [Get skills, plugins, connectors, and tools into threads](#get-skills-plugins-connectors-and-tools-into-threads) describes |
| Permission rules in `.claude/settings.json` | Not applied. Approve tool calls inside the thread, as [Unblock a thread waiting on approval](#unblock-a-thread-waiting-on-approval) describes, or [run the thread as a Remote Control session](#run-a-thread-on-your-own-computer) |
| Hooks in `.claude/settings.json` | Not run. To use your hooks, [run the thread as a Remote Control session](#run-a-thread-on-your-own-computer) |
| `env` in `.claude/settings.json` | Not applied. To give shell commands an environment variable, set it in the [cloud environment](#choose-an-environment-for-threads) |

#### Threads that skip repository skills

A cloud thread doesn't load its repositories' skills, agents, or commands in cases such as these:

* **Older thread**: if the thread started before October 1, 2026, ask Claude to start a new one
* **Repository name that starts with a dot**: if the thread started before December 8, 2026 and a repository name other than `.github` or `.permissions` starts with a dot, ask Claude to start a new thread
* **Self-hosted environment**: [add your skills, agents, and commands to the runner image](/docs/en/self-hosted-environments-configuration#how-each-session’s-config-is-assembled)

### Choose an environment for threads

Every new cloud thread starts in the project's [cloud environment](/docs/en/cloud-environments). The environment sets which domains threads can reach, which environment variables they have, which network secrets are added to their requests, and what the setup script installs before Claude starts. Cloud threads use a default environment until you pick one in **Project settings > Environment**.

If cloud threads need to reach an internal API or a private package registry, or need a token your machine normally holds, change the environment rather than the project: see [Network access](/docs/en/cloud-environments#network-access), [Add network secrets](/docs/en/cloud-environments#add-network-secrets), and [Setup scripts](/docs/en/cloud-environments#setup-scripts).

### Get skills, plugins, connectors, and tools into threads

Cloud threads don't have the skills, MCP servers, plugins, and tools installed only on your machine. A thread that Claude runs on your machine through [Remote Control](/docs/en/remote-control) uses what's installed there. To make skills, plugins, MCP servers, and tools available to cloud threads, do the following:

* Skills: enable them for your claude.ai account, and cloud threads load the [skills you enable there](/docs/en/skills#skills-in-cowork-and-cloud-sessions), apart from [some threads in a self-hosted environment](/docs/en/self-hosted-environments-configuration#how-each-session’s-config-is-assembled). For skills committed to a repository, see [What threads pick up from your repositories](#what-threads-pick-up-from-your-repositories).
* Plugins: enable them for your claude.ai account at [claude.ai/customize/plugins](https://claude.ai/customize/plugins), and the cloud threads that Claude starts load them.
* MCP servers: cloud threads get their MCP tools from the connectors on your claude.ai account, which are MCP servers you connect once at [claude.ai/customize/connectors](https://claude.ai/customize/connectors). [How connectors reach Claude Code](/docs/en/mcp#how-connectors-reach-claude-code) lists the rules for cloud sessions and the settings that turn connectors off.
* Command-line tools and packages: install them in the environment's [setup script](/docs/en/cloud-environments#setup-scripts).

To see which connectors a running cloud thread has at claude.ai/code, open the thread and select **Connectors** from the **+** menu beside its message box. Turning a connector off there removes it from that thread and saves that as your account default, so new threads and claude.ai chats start without it until you turn it back on. A cloud thread picks up a connector you add or reconnect after the next message you send it.

## Project settings reference

You change project settings at claude.ai/code or in the desktop app, not in `settings.json`. Open **Project settings** from **Settings** in the project's sidebar menu or from the gear in the project header.

Settings save as you change them; a text field you're editing, such as the goal or instructions, shows **Save changes** and **Discard** until you leave it.

| Setting | Section | What it controls |
| :- | :- | :- |
| Name and icon | General | The project's name and icon in the sidebar |
| Initial goal | Memory | The project's one-line goal |
| Coordinator | General | The model for Claude in the project conversation |
| Threads | General | The model and [effort level](/docs/en/model-config#adjust-effort-level) for new threads |
| Project instructions | General | [Standing rules](#give-a-project-standing-context) every new thread receives |
| Repositories in every thread | Environment | The repositories new cloud threads clone |
| Cloud environment | Environment | The [cloud environment](#choose-an-environment-for-threads) new cloud threads run in |
| Usage | Usage | [Token use](#usage-and-cost) by thread |
| Memory | Memory | The project's [memory files](#give-a-project-standing-context) |
| Continue threads automatically when usage limits reset | General | Whether a thread or the project conversation that [stops at a usage limit](#usage-limit-reached) continues on its own when the limit resets. On by default. |
| Let Claude access this project from elsewhere | General | Whether Claude in [your other projects](#read-another-project) can read this project and manage its threads. Off by default, unless you allowed access in Claude Duet. |
| Let this project and other projects message each other | General | Whether this project can [message your other projects](#message-another-project) and receive messages from them. On by default. |
| Restart Claude | Advanced | Restarts the project conversation when [Claude stops responding there](#claude-hasnt-responded) |
| Pause | Advanced | Pauses the project; see [Pause, archive, or delete a project](#pause-archive-or-delete-a-project) |

### Pause, archive, or delete a project

Use the **Pause** button in **Project settings > Advanced**, and the **Archive** and **Delete** options in the project's sidebar menu:

* **Pause**: interrupts the project conversation and every running cloud thread, and blocks new threads, scheduled task runs, and messages until you resume it. Click **Resume** in the same place or on the banner that replaces the project's message box; a paused thread continues when you send it a message after that.
* **Archive**: hides the project from the sidebar and archives its cloud threads, which stops any that were running or watching a pull request. Scheduled tasks in the project don't run while it's archived. To bring the project back, open it from the Projects page and click **Unarchive**, then tell Claude in the project conversation which work to pick up.
* **Delete**: removes the project along with its threads, its memory, and its files, and turns off the project's scheduled tasks. This can't be undone. Branches and pull requests the threads pushed to GitHub aren't affected.

After you pause or archive the project, a [thread on your computer](#run-a-thread-on-your-own-computer) keeps running. To stop that thread, click the laptop icon in its header and select **Disconnect**.

## Turn Projects on for your organization

To turn Projects on for a Team or Enterprise organization, an [Owner](/docs/en/server-managed-settings#access-control) needs to turn on three settings in this order: **Cloud sessions**, **Chat and Cowork unified**, and **Project coordinator**. On a Team plan, the **Project coordinator** setting can be on by default, and you can [turn it off](#turn-projects-off). Some organizations can't use Projects, so check the [organization and seat requirements](#organization-and-seat-requirements) before you start.

**1. Turn on Cloud sessions**

Go to [**Organization settings > Claude Code**](https://claude.ai/admin-settings/claude-code) and turn on the **Cloud sessions** setting.

**2. Turn on Chat and Cowork unified**

Go to [**Organization settings > Capabilities**](https://claude.ai/admin-settings/capabilities) and turn on **Chat and Cowork unified**, the setting for the [unified Claude experience](https://support.claude.com/en/articles/16761823-claude-cowork-and-chat-are-one-claude).

**3. Turn on Project coordinator**

Go to [**Organization settings > Projects**](https://claude.ai/admin-settings/projects) and turn on the **Project coordinator** setting. [Project coordinator](#how-a-project-is-organized) is the role Claude takes in a project.

![The Projects page of organization settings, showing the Project coordinator setting marked Beta with its toggle turned on.](https://mintcdn.com/claude-code/m8g1GCAfXOC2S2lu/images/projects-admin-coordinator-light.png?fit=max\&auto=format\&n=m8g1GCAfXOC2S2lu\&q=85\&s=88b5f523430e9211c50926447a6bb5c1)

To confirm Projects are on, go to [claude.ai/code/projects/browse](https://claude.ai/code/projects/browse) and check that it has a **New project** button.

For billing and data exports, see the Help Center article [Turn on the new version of projects for your Team or Enterprise organization](https://support.claude.com/en/articles/18672918-turn-on-the-new-version-of-projects-for-your-team-or-enterprise-organization).

### Organization and seat requirements

Projects aren't available to some organizations, including those that have:

* [HIPAA enabled](/docs/en/hipaa-setup)
* [Zero Data Retention](/docs/en/zero-data-retention)
* Customer-managed encryption keys (CMEK)
* Some [custom data retention](https://support.claude.com/en/articles/10440198-configure-custom-data-retention-controls-for-enterprise-plans) settings. If yours is one of them, you see "Projects isn't available for organizations with a custom data retention period" when you turn on the **Project coordinator** setting.

On Enterprise, members need a [seat type](https://support.claude.com/en/articles/13393991-purchase-and-manage-seats-on-enterprise-plans) other than **Lite**, such as **Standard** or **Chat**. To change a member's seat type, go to [**Organization settings > Members**](https://claude.ai/admin-settings/members).

### Give custom roles access to Projects

If your Enterprise organization uses [custom roles](https://support.claude.com/en/articles/13930452), a member on a custom role needs six permissions to use Projects. Turn the permissions on in the role at [**Organization settings > Roles**](https://claude.ai/admin-settings/roles):

* **Chat section**: **Chat**, **Code execution and file creation**, **Chat and Cowork unified**, and **Projects**
* **Claude Code section**: **Claude Code** and **Claude Code cloud sessions**. A member on a **Standard** or **Chat** seat needs these two permissions too.

When a custom role is missing one of the six permissions, you see an **On for some roles** caption beside the **Project coordinator** toggle at [**Organization settings > Projects**](https://claude.ai/admin-settings/projects). To add the missing permissions, select **Edit role access** beside the toggle.

If a role uses the **All generally available** option, also turn on the **Projects** permission in that role, because Projects are in beta.

### Members keep classic projects

After you turn Projects on, members keep their classic projects, the kind they already have in claude.ai chat and Cowork.

A member can upgrade a classic project they created, from that project's page. Some projects can't be upgraded, such as a shared or archived project.

After an upgrade, the member has two projects, the new one and the original:

* **The new project**: has copies of the original's instructions, files, and memory. Its `UPGRADE-NOTES.md` file lists anything that was skipped.
* **The original**: archived. The member can restore it from its page with the **Restore** button. The new project stays, and what they added to it isn't copied back.

### Turn Projects off

To turn Projects off, go to [**Organization settings > Projects**](https://claude.ai/admin-settings/projects) and turn off the **Project coordinator** setting. While it's off, members can still open, read, pause, archive, and delete their projects, but they can't send messages or start threads. In place of the message box, they see a message such as "Project coordinator is off for your organization. Ask your admin to turn it on."

[Cloud scheduled tasks](/docs/en/routines) in a project skip their runs while the **Project coordinator** setting is off.

#### Stop threads that are already running

When you turn the **Project coordinator** setting off, threads that are already running aren't interrupted. To stop them, ask members to do this:

* **Cloud threads**: [pause their projects](#pause-archive-or-delete-a-project), then resume them after you turn the **Project coordinator** setting back on.
* **Threads on their own computer**: [quit the desktop app or `claude remote-control`](#run-a-thread-on-your-own-computer), whichever they connected the folder with.

## Usage and cost

A thread that stops at your plan's limit waits and by default continues on its own when the limit resets. Its work then counts against your next usage window. To keep threads from continuing, see [A thread hit the usage limit](#usage-limit-reached).

If you need more usage than your plan includes, [add usage credits to your subscription](/docs/en/costs#add-usage-credits-to-your-subscription). If you manage a Team or Enterprise organization, see [Manage costs for your organization](/docs/en/costs#manage-costs-for-your-organization) and the [Claude Enterprise consumption guide](https://support.claude.com/en/articles/14782391-claude-enterprise-consumption-guide).

### What draws on your plan

You reach your usage limits sooner with a project than with a single session, especially on a Pro plan.

Running threads, the project conversation, and threads watching a pull request each use your plan:

* **Running threads**: each is a full session, and several can run at once.
* **The conversation**: Claude uses tokens of its own reading what threads report and deciding what to do next.
* **Threads watching a pull request**: an idle thread wakes up and uses your plan again when CI fails or a review comment arrives on its pull request. To stop that, ask in the thread for it to stop watching the pull request.

An idle project uses your plan only when something wakes it, such as a scheduled task, a watched pull request, or a thread [waiting on a limit](#usage-limit-reached).

### See and reduce a project's usage

Open **Usage** in **Project settings** to see token use by thread and how much went to the project conversation. You can bring usage down in the following ways:

* When a thread has been idle longer than the [cache lifetime](/docs/en/prompt-caching#cache-lifetime), ask Claude to start a fresh thread for new work. The idle thread re-reads its whole conversation when a follow-up reaches it, so a fresh thread can use less.
* For work that doesn't need the largest model, [choose a smaller model](#choose-models-and-let-claude-manage-context), or a lower effort level for threads.
* Ask Claude in the project conversation to run fewer threads at a time, or to answer small questions itself instead of starting a thread.

## How projects relate to other Claude Code features

Several Claude Code features let more than one session work at the same time, so running work in parallel is not by itself what a project is for. In a project, Claude starts and tracks the sessions instead of you, and each one starts from the same instructions. This is how each neighboring feature connects to a project:

* **Claude Tag**: [Claude Tag](https://claude.com/docs/claude-tag/overview) is Claude in your team's Slack channels, on Team and Enterprise plans. Anyone in a channel can give it work, everyone in the channel sees and steers it, and it uses connections an admin set up for that channel.

  You give a project its work, and it uses your own GitHub access and connectors. [How Claude Tag differs from Cowork and Claude Code](https://claude.com/docs/claude-tag/concepts/how-it-works#how-claude-tag-differs-from-cowork-and-claude-code) has the side-by-side.
* **Cloud sessions**: every thread is a [cloud session](/docs/en/claude-code-on-the-web) unless you let Claude run it on your machine. Either way, Claude starts and tracks it instead of you. You can also [bring the work of a cloud session you started yourself into a project](#start-from-an-existing-cloud-session).
* **Scheduled tasks**: when you ask for scheduled work in a project, Claude creates a [cloud scheduled task](/docs/en/routines) that runs as threads in that project and appears in its **Scheduled tasks** view. Scheduled tasks you create outside a project keep working on their own.
* **Remote Control**: [Remote Control](/docs/en/remote-control) connects claude.ai to a Claude Code session running on your machine. A project [uses it to run a thread on your computer](#run-a-thread-on-your-own-computer).
* **Local sessions and agent view**: a session you start yourself in your terminal or IDE stays outside your projects, though you can [bring its work into one](#start-from-an-existing-cloud-session). [Agent view](/docs/en/agent-view) is a screen for tracking several local sessions side by side, and you still start each one and give it its task yourself.
* **Worktrees**: a [worktree](/docs/en/worktrees) gives each local session its own working copy of a repository. Cloud threads don't need them: each clones its repositories into its own cloud sandbox and works on its own branch.
* **Agent teams**: an [agent team](/docs/en/agent-teams) is one terminal session that starts teammate sessions for a single task.
* **Subagents**: a [subagent](/docs/en/sub-agents) runs inside one session, does a side task in its own context window, and returns a summary to that session. A project's threads are whole sessions that Claude starts and that report back to the project conversation, and a thread can still use subagents for its own side tasks.

[Run agents in parallel](/docs/en/agents) compares these options side by side.

### Classic projects

A classic project is the earlier kind of project in claude.ai chat and Cowork. It groups conversations and reference files, without threads or a [Project coordinator](#how-a-project-is-organized). To use or upgrade one, see [What are projects?](https://support.claude.com/en/articles/9517075-what-are-projects). If you're an Owner, see [Members keep classic projects](#members-keep-classic-projects).

## Limitations

* With a Claude account, projects are available at claude.ai/code, in the desktop app, and in the Claude mobile app. They aren't available in the terminal CLI, the VS Code extension, or the JetBrains plugin.
* Project threads are [cloud sessions](/docs/en/claude-code-on-the-web), or sessions on your own machine connected through [Remote Control](/docs/en/remote-control). [Security](/docs/en/security#cloud-execution-security) and [Data usage](/docs/en/data-usage) cover how cloud sessions are isolated and what's retained, and [Connection and security](/docs/en/remote-control#connection-and-security) covers how a thread on your machine connects and what's stored.
* A cloud thread's sandbox pauses between turns and resumes when the thread continues. If the sandbox can't be resumed, the thread continues from a fresh clone, so uncommitted changes can be lost. On long tasks, ask Claude to commit and push work in progress.
* A project belongs to one user. You can't share a project with another user.
* A thread belongs to one project. You can't move or copy a thread to another project, or move it out to stand alone. To bring work in, choose [**Move to project**](#move-into-a-project) for a chat or cloud session, or [**Continue in project**](#start-from-an-existing-cloud-session) where a session's menu shows that instead. You can't merge two projects into one.

## Troubleshooting

For the GitHub setup prompts in the **New project** dialog, see [Set up GitHub access](#set-up-github-access).

### A thread looks stuck

Claude doesn't post each step a thread takes, so a thread that shows as running with no new messages in the project conversation is usually still working. A new cloud thread also provisions its [cloud environment](/docs/en/cloud-environments) before Claude begins, so its first update takes a moment. Open the thread to see what it's working on. If the thread is waiting on a permission prompt, answer it there.

### Threads guessed or stalled instead of asking

When several threads come back having assumed something wrong, worked around missing access, or stopped with "blocked", the cause is usually the same gap in the project's setup rather than a problem with each task. Sort out which threads are sound before you fix anything:

1. Ask Claude in the conversation: "For every open thread, list what you asked it to do, what it assumed or couldn't reach, and what it's waiting on." Claude reads each thread and answers in the conversation.
2. For threads that started from a wrong assumption, open the thread from the **Threads** tab and mark it resolved from its menu, or tell it what to do instead. Its branch and any pull request stay on GitHub until you delete them.
3. Fix the gap once, in [project instructions](#give-a-project-standing-context) or the [environment](#choose-an-environment-for-threads), then send one thread before sending the rest of the work again as new threads.

### Claude's replies aren't getting through

If the project conversation shows a "Claude's replies aren't getting through" banner, click **Restart Claude** on it. You can also go to **Project settings > Advanced** and click **Restart** in the **Restart Claude** row. Claude reconnects to the conversation; any reply it was in the middle of writing is lost, and threads aren't affected.

### Repository access errors

These messages mean a thread or the project can't reach one of its repositories:

* **"Couldn't start the session — Claude doesn't have GitHub access to this project's repository"**, reported before the thread starts, when the Claude GitHub App isn't installed on that repository, is suspended, or isn't linked to the GitHub account you connected.
* **"Unable to access your repository"**, reported by a thread when its clone fails: GitHub rejected the clone, the repository wasn't found under the name the project has, or the branch the thread was asked to start from doesn't exist.

To fix GitHub access, click the button the message offers, such as **Install on GitHub** or **Select repositories**. If there's no button, follow [Set up GitHub access](#set-up-github-access). After the fix, ask Claude in the project conversation to start a new thread for the same work.

### A thread hit the usage limit

When a thread or the project conversation stops at your plan's five-hour or weekly limit, it waits and by default continues on its own when the limit resets.

To keep a thread or conversation from continuing, turn off **Continue threads automatically when usage limits reset** in [**Project settings > General**](#project-settings-reference) before the reset. The setting is for the whole project. To continue with the setting off, send the thread or conversation a message after the reset. [Usage limit errors](/docs/en/errors#youve-hit-your-session-limit) explain the limits and when they reset.

### Additional usage credits are required

A thread or the project conversation made a request your plan covers only with usage credits, and usage credits aren't turned on. For example, it asked for a model or context size your plan doesn't include. [Add usage credits to your subscription](/docs/en/costs#add-usage-credits-to-your-subscription) covers who can turn them on or buy them on each plan. Once credits are available, send another message to retry.

### Lost contact with your folder

A thread running on your computer shows this when the Claude Code session there stopped responding, usually because the computer went to sleep or the desktop app or `claude remote-control` quit. Wake the computer. If the desktop app or `claude remote-control` is no longer running there, start it again:

* **Desktop app**: reopen the app and confirm the [Remote Control dropdown](/docs/en/desktop#choose-what-remote-control-does) is still set to **Continue and start new sessions** or **Only start new sessions**
* **Terminal**: run `claude remote-control` again in the same folder

### Other messages

These messages name their own cause. The table gives the next step for each.

| Message | What to do |
| :- | :- |
| "Unable to connect to repository" with "Claude couldn't reach GitHub to fetch your repository" | Wait a moment, then ask Claude in the project conversation to start a new thread for the same work |
| "Unable to connect to repository" with "Claude couldn't access your repository or environment" | Your GitHub account needs push access to the repository, and the environment must still exist. Check both in **Project settings > Environment**, then retry |
| "Couldn't show the setup proposal" | The app you have open is older than the **Setup recommendations** Claude sent. Refresh the page or restart the desktop app, or ask Claude to propose the setup again |
| "The project's environment was removed" | Choose a different environment in **Project settings > Environment**; the change applies to new threads |
| "Setup script failed" | [Setup script failed](/docs/en/web-quickstart#setup-script-failed) lists common causes. Fix the script in the environment, then ask Claude in the project conversation to run the task in a new thread, so the script runs again |
| "Claude ran out of context on this turn" | The thread filled its context window. If the message says the thread continues in a fresh session, it carries on by itself; otherwise ask Claude in the project conversation to start a new thread for the remaining work |
| "Claude is out of date on your device" | The computer you picked to run a thread needs Claude Code v2.1.302 or later. Update Claude Code there, or update the desktop app if that's what connects the folder. Then ask Claude to run the task again |
| "Reached the turn limit" | The thread reached the cap on agentic turns that [`CLAUDE_CODE_MAX_TURNS`](/docs/en/env-vars) sets. Send another message to continue, or raise or remove that variable where it's set |

## Related resources

* [Use Claude Code in the cloud](/docs/en/claude-code-on-the-web): how the cloud sessions behind each cloud thread work, including GitHub access options and auto-fix on pull requests
* [Configure cloud environments](/docs/en/cloud-environments): change what cloud threads can reach on the network, give them environment variables and network secrets, and install tools with a setup script
* [Automate work with scheduled tasks](/docs/en/routines): schedules, triggers, and management for scheduled tasks, including the ones Claude creates from a project
* [Manage multiple agents with agent view](/docs/en/agent-view): run and track several sessions on your own machine when the work needs tools or services only your machine can reach
* [Projects redesigned: from folder to conversation](https://claude.com/blog/projects-redesigned): the launch announcement, with the thinking behind making a project a conversation with Claude