# Scan your codebase for vulnerabilities
Source: https://code.claude.com/docs/en/claude-security

Install the Claude Security plugin to scan your codebase for vulnerabilities in a Claude Code session and turn findings into patches you review and apply.

The Claude Security plugin runs a multi-agent vulnerability scan of your codebase inside a Claude Code session. [By default](#choose-a-scan-effort), when you scan a whole repository, Claude agents map your architecture, hunt for vulnerabilities, and independently review every finding before writing the report.

Use the plugin to scan a whole repository or [only a set of changes](#scan-only-your-changes), such as a branch's diff, a pull request's diff, or a single commit. Then turn the findings you choose into patches that you review and apply yourself. Scan only code that you own or have permission to test.

Run a scan in your session, your shell, or GitHub Actions:

* **In your session**: [scan and fix your codebase](#scan-and-fix-your-codebase) with [whichever models you have access to in Claude Code](#models-and-providers)
* **From your shell**: use the [`claude-security` command](#scan-from-your-shell)
* **In GitHub Actions**: add the plugin's job to [scan pull requests](#scan-pull-requests-in-github-actions)

A scan in your session or shell counts toward your [usage](/docs/en/costs), and a scan in GitHub Actions counts toward the account that owns the job's model credential.

> [!NOTE]
>
> If you want a managed service that monitors your repositories, or want to run scans on [Claude Mythos](https://platform.claude.com/docs/en/about-claude/models/introducing-claude-fable-5-and-claude-mythos-5), see the [Claude Security](https://claude.com/product/claude-security) product, available on the Enterprise plan.

The plugin is also distinct from review tools already in Claude Code: the [security guidance plugin](/docs/en/security-guidance) reviews code as Claude writes it, and [Code Review](/docs/en/code-review) reviews pull requests. For how the layers stack, see [How the plugin fits with other security tools](#how-the-plugin-fits-with-other-security-tools).

## Prerequisites

To run the plugin, you need:

* A paid plan, Anthropic API access, or a [third-party provider](#models-and-providers), for the [dynamic workflows](/docs/en/workflows) the scan uses to orchestrate its agents. On Pro, turn them on from the Dynamic workflows row in `/config`.
* Python 3.9 or later available on your `PATH` as `python3`. Check with `python3 --version`. The plugin's tooling uses only the Python standard library.
* Linux, macOS, or Windows.
* Git, for change scans and for turning findings into patches; those jobs don't support other version control systems. A full scan works in any directory, with or without version control.

## Models and providers

The plugin makes no model calls of its own, so a scan in your session needs no separate API key or provider setting.

* **Model**: the agents that hunt for vulnerabilities, verify findings, and write and review patches run on [your session's model](/docs/en/sub-agents#choose-a-model). To change it, run [`/model`](/docs/en/model-config#setting-your-model) in your session before you start a scan. A few supporting steps use the [`sonnet` alias](/docs/en/model-config#model-aliases) instead.
* **Provider**: scans run on a paid plan, with Anthropic API access, or on a [third-party provider](/docs/en/third-party-integrations) such as [Amazon Bedrock](/docs/en/amazon-bedrock), [Google Cloud's Agent Platform](/docs/en/google-vertex-ai), or [Microsoft Foundry](/docs/en/microsoft-foundry).

On a third-party provider, the `sonnet` alias can resolve to a different version than it does on the Anthropic API. If your account can't use that version, [pin your model versions](/docs/en/model-config#pin-models-for-third-party-deployments), including `ANTHROPIC_DEFAULT_SONNET_MODEL`.

[Automatic model fallback](/docs/en/model-config#automatic-model-fallback) re-runs a request that a model's safeguards flag. On Amazon Bedrock, Google Cloud's Agent Platform, and Microsoft Foundry, the request can end with a refusal message instead, depending on [how your deployment is set up](/docs/en/model-config#enable-fallback-on-bedrock-agent-platform-and-foundry).

## Install the plugin

In the VS Code extension or the desktop app, install it by following [Install a plugin](/docs/en/plugins/install#install-a-plugin).

To install the plugin in a terminal from the [official Anthropic marketplace](/docs/en/plugins/anthropic-marketplaces), run `claude`, then paste this command at the Claude Code prompt:

```text theme={null}
/plugin install claude-security@claude-plugins-official
```

In the panel that opens, select **Install for you (user scope)** to have the plugin in all your projects. When you see `Plugin is now active.`, you're ready to [scan and fix your codebase](#scan-and-fix-your-codebase).

To fix an install error, search for its message in [Troubleshoot plugins](/docs/en/plugins/troubleshooting).

### Update the plugin

If a command or option doesn't work, [check](/docs/en/plugins/install#install-a-plugin) that you have version 0.13.1 or later of the plugin.

To update the plugin yourself, see [Update plugins now](/docs/en/plugins/install#update-plugins-now). Claude Code also [updates the plugin automatically](/docs/en/plugins/install#keep-plugins-updated) unless auto-update is turned off.

### Uninstall the plugin

To remove the plugin, uninstall it from the `/plugin` menu, or run `claude plugin uninstall claude-security` in your terminal.

## Scan and fix your codebase

At the Claude Code prompt, `/claude-security` opens a menu of jobs, such as scanning the codebase, scanning a set of changes, and suggesting patches. The happy path runs a full scan, then turns its findings into patches:

**1. Start from a clean working tree**

If you want patches later, commit all your changes and untracked files, or stash them with `git stash -u` from your shell until the scan ends.

**2. Open the Claude Security menu**

Start Claude Code in your repository, run `/claude-security`, and pick **Scan codebase**.

**3. Choose what to scan**

The plugin reads your repository first, then offers the whole repository or a focused area. Pick the whole repository, or answer "I don't know" and the plugin picks a sensible default for your repository's size.

**4. Confirm the run**

A scan may take a while, may use a significant number of tokens, and needs Claude Code left open while it completes. Nothing runs until you confirm.

**5. Read the report**

When the scan starts in a terminal session, the plugin's [live view](#watch-a-running-scan), on by default, opens with a live map of the code. You can also follow each stage with [`/workflows`](/docs/en/workflows#watch-the-run) in the terminal. Results are written to a timestamped directory in the folder where you started Claude Code, described in [Read the scan results](#read-the-scan-results).

**6. Turn findings into patches**

Run `/claude-security` again and pick **Suggest patches**, then choose which findings to address. Reviewed patches are written to the report's `patches/` folder; [Fix findings](#fix-findings) covers how each patch is built and reviewed, and what to check afterward.

**7. Apply the patches you accept**

Read each patch's [note](#patches-are-never-applied-automatically), then apply the patch from your shell at the root of your repository with `git apply`, in its own pull request. Patches aren't applied automatically.

You can also ask for a job directly, as arguments to the command, such as `/claude-security scan my branch`. Or ask in plain language, such as "scan the whole repo with the Claude Security plugin". The plugin works best in [auto mode](/docs/en/permission-modes), which lets the scan proceed without a permission prompt at each step.

### Watch a running scan

When you start a scan in a terminal session, the plugin's [mod](/docs/en/plugins/mods/overview) opens a live view of the scan in a pane or a band above the prompt. You need Claude Code v2.1.292 or later.

* **Close it**: press `Ctrl+X X` to shrink the pane to a band, and again to hide the band
* **Reopen it**: enter `/claude-security-view` while the scan runs
* **Turn it off**: enter `/plugin configure claude-security` and change **Live scan view**

### Continue a stopped scan

If a scan in your session stops before it writes its report, you can continue it, unless the session says that safeguards stopped one of the scan's agents. In that case, start a new scan instead.

To continue, leave your checkout and the scan's `CLAUDE-SECURITY-<timestamp>/` directory unchanged, and enter `/claude-security continue the scan` in the session that ran it. If you closed that session, [resume it](/docs/en/sessions#resume-a-session) first.

### Scan only your changes

When your branch has commits its base doesn't, the `/claude-security` menu offers to scan only that diff, so you can check a branch before merging. Before a change scan, commit the edits you want scanned and stash the rest with `git stash -u`, or run a [full scan](#scan-and-fix-your-codebase), which reads the working tree.

To scan one of your open pull requests or a single commit, check it out from your shell first, then ask at the Claude Code prompt:

* **Pull request**: run `git checkout feature-auth`, naming the pull request's branch, then `/claude-security scan my branch`
* **Single commit**: run `git checkout abc1234`, then `/claude-security scan commit abc1234`

### Scope large repositories

On a large repository, scan one area at a time instead of the whole tree. Pick one of the focused scopes the plugin offers, such as your API layer or your authentication code, and the run sizes itself to what you pick. The report's coverage section states what was and wasn't examined. Run another scan on a different area anytime.

### Choose a scan effort

Scan effort sets how deep a scan goes. Your findings go through the same independent verification at `low`, `medium`, and `high`.

* **`low`**: a quick first look. It skips the architecture map when you scan your codebase.
* **`medium`**: the default.
* **`high`**: what `medium` does, plus more hunting for vulnerabilities in the same code.

Name the scan effort in your request at the Claude Code prompt, such as for a part of your codebase or for your changes:

* **Part of your codebase**: `/claude-security scan my public API code at high`
* **Your changes**: `/claude-security scan my branch at high`

If a scan of a large repository finds less than you expect, choose `high` scan effort, scan a second time, or do both. Each can report findings that one `medium` scan doesn't.

A codebase scan can cost a lot of tokens, and the cost grows with the size of the repository, the scan effort, and the model. To spend less, scan a [smaller area](#scope-large-repositories), choose `low`, or [change the model](#models-and-providers) before you start.

### Run a more thorough change scan

Replace the [scan effort](#choose-a-scan-effort) with `--change-scan-effort high`, such as `/claude-security scan my branch --change-scan-effort high`. More agents read the change than at `high` scan effort, so the scan takes longer and costs several times as much. Its report also lists vulnerabilities older than the change.

### Tell a scan about your system

To give a scan facts about your system, name up to 10 files in the folder that you scan or type your own notes.

Give them in your request, or when the scan asks:

```text theme={null}
/claude-security scan this repository, and read docs/arch.md first
```

Give only notes and files that are up to date and that you trust, because a wrong statement can hide a vulnerability. Keep your README and `SECURITY.md` up to date too, because the scan weighs what they say about trusted users and intended behavior.

To [get patches](#scan-and-fix-your-codebase) from this scan, commit the files that you name instead of stashing them.

### Read the scan results

After a scan in your session, find its results in a timestamped `CLAUDE-SECURITY-<timestamp>/` directory in the folder where you started Claude Code:

* **`CLAUDE-SECURITY-RESULTS.md`**: the report, with each finding's ID, such as `F1`, plus its impact, exploit scenario, severity, confidence, and recommendation
* **`CLAUDE-SECURITY-RESULTS.jsonl`**: the same findings in machine-readable form, one JSON object per line
* **`CLAUDE-SECURITY-RESULTS.sarif`**: the same findings as a [SARIF 2.1.0](https://docs.oasis-open.org/sarif/sarif/v2.1.0/sarif-v2.1.0.html) log for GitHub code scanning and any other tool that reads the standard. The scan classifies findings under their [CWE](https://cwe.mitre.org/) weakness categories
* **`CLAUDE-SECURITY-REVISION-<commit>.json`**: the revision stamp, recording which commit was scanned, at what [scan effort](#choose-a-scan-effort), whether uncommitted changes were part of the scanned tree, and how thoroughly the run was verified. A scan outside version control stamps `UNVERSIONED` in place of the commit

That directory is the only change a scan makes to your checkout, and it carries its own `.gitignore`, so a stray `git add` doesn't sweep a report into a commit. Some packaging and deploy tools don't read that file, so move report directories out while you package or deploy. To keep a report in history for an audit trail, delete that one `.gitignore` file and commit the directory.

Findings only appear in the report after independent verifier agents analyze them, which keeps reports short and worth reading. Scans are nondeterministic: two scans of the same code can surface different findings. Run scans regularly.

## Fix findings

Start the fix flow by picking **Suggest patches** from the `/claude-security` menu, or ask in plain language, such as "fix finding F3", then pick which findings from the report to address. Each patch is drafted in a scratch copy of your repository. An agent can still edit your own files by mistake, so run `git status` when the job ends.

Before delivery, an agent independent of the one that wrote the patch reviews it. It runs your project's tests when it can, and reads the diff on its own terms for anything new it might introduce.

That review has to vouch that the patch:

* Addresses its one finding
* Introduces no new vulnerability
* Leaves behavior otherwise unchanged

When the review can't vouch for all three, the plugin writes a short note explaining why instead of a patch.

### Patch from an older report

You can still use a scan's report after new commits, but only if the scanned commit is in your current history. If it isn't, take the fresh scan that the plugin offers.

### Patches are never applied automatically

Applying a patch is your decision. Patches are written to the report's `patches/` folder, one `F<n>.patch` per patched finding with a note beside it explaining the change. Ask Claude to apply one and open a pull request, or apply it from your shell at the root of your repository.

Read the patch's note, `F<n>.md`, first, because it has the exact command, such as:

```bash theme={null}
git -C "$(git rev-parse --show-toplevel)" apply CLAUDE-SECURITY-<timestamp>/patches/F1.patch
```

Apply each patch in its own pull request so it can be reviewed and tested on its own. If `git apply` refuses a patch, read its note.

## Triage findings you already have

Vulnerability Triage checks whether the findings in a list hold up against your code. The list can be a SARIF 2.1.0 file from another scanner, or the `CLAUDE-SECURITY-<timestamp>/` directory of an earlier scan. Triage only a list from a source that you trust.

If you want patches later, leave nothing uncommitted or untracked but the list itself. Start Claude Code in the directory that the findings' file paths are relative to, usually your repository's root.

Then enter the command with the list's path:

```text theme={null}
/claude-security triage results.sarif
```

The report is `FINDINGS-TRIAGE.md`, in a new `CLAUDE-SECURITY-<timestamp>/` directory. Findings that the triage rejects are under **Not validated**. Check that section yourself, because the triage is more likely to reject a real finding that your list describes in only a few words. `FINDINGS-TRIAGE.sarif` beside the report is your list with the verdicts added.

To turn the report's valid findings into patches, accept the offer at the end of the triage. If you commit, pull, or switch branches first, start a new triage. See [Fix findings](#fix-findings) for what to check after a patch job.

## Create a threat model

The `/claude-security:threat-model` command drafts a threat model, a file that you can give to later scans.

Start Claude Code at the root of your repository and enter:

```text theme={null}
/claude-security:threat-model
```

Claude reads your code and any scan report, then asks about your system and what else it may read: folders, your [connectors](/docs/en/mcp), or text that you paste.

> [!WARNING]
>
> If you let Claude read your connectors, its search terms leave your machine, and they can include words from that report. Claude can be misled by what it reads there, or by text that you paste.

When Claude shows a draft:

1. Check it before you choose **Yes** to save it as `.claude-security/threat-model.md`, because a wrong statement can hide a vulnerability from a later scan.
2. If there's a scan report, choose whether Claude writes `CLAUDE-SECURITY-PRECONDITIONS.md` in the report's folder. That file says whether each finding's preconditions are `met`, `not met`, or `not shown` in the sources that Claude read.
3. When Claude finishes, enter [`/clear`](/docs/en/commands#all-commands) before you run another command of the plugin.

To be sure that a scan reads the threat model, [name it in your request](#tell-a-scan-about-your-system).

## Analyze your attack surface

An attack surface analysis examines the parts of your project that an attacker can reach, and proposes changes to shrink that attack surface.

Start Claude Code at the root of your repository, in [auto mode](/docs/en/permission-modes#switch-permission-modes) where it's [available](/docs/en/permission-modes#eliminate-prompts-with-auto-mode), and enter:

```text theme={null}
/claude-security:attack-surface-analysis
```

An analysis may take a long time and use a significant number of tokens. Until it ends, leave Claude Code open, and don't commit, switch branches, or edit files.

An analysis doesn't replace a [scan](#scan-and-fix-your-codebase), which looks for vulnerabilities. The analysis looks for:

* Code that the default configuration reaches but no default feature uses
* Sensitive code reachable before login or without any user action
* Combinations of options that silently turn off a security feature

The report is `CLAUDE-SECURITY-<timestamp>/CLAUDE-SECURITY-RESULTS.md`, in the folder where you started Claude Code. If the analysis wrote patches, `attack-surface-patches/PATCHES.md` beside it describes them. Treat findings and patches as untested until you check them yourself.

## Scan from your shell

The `claude-security` command scans the folder that you run it in, and writes the [scan report](#read-the-scan-results) there. The scan runs inside the [plugin's sandbox](https://github.com/anthropics/claude-plugins-official/blob/main/plugins/claude-security/README.md#running-in-a-sandbox).

The sandbox runs only on Linux:

* **Linux**: you need kernel 5.19 or later on x86-64 or arm64, Python 3.10 or later, and a user other than root. On Ubuntu 24.04 or later, add `--sudo`, which sets up the sandbox with `sudo`. If your system doesn't meet these requirements, [scan in a session](#scan-and-fix-your-codebase).
* **Windows**: add `--no-sandbox`, or the command stops
* **macOS and WSL 2**: the command isn't supported, so [scan in a session](#scan-and-fix-your-codebase)

> [!WARNING]
>
> The command doesn't load your repository's `.claude/` settings or hooks, so the deny rules there don't apply. In the sandbox, your organization's [server-managed settings](/docs/en/server-managed-settings#security-considerations) don't apply either. If you add `--no-sandbox`, the scan runs in [auto mode](/docs/en/permission-modes#eliminate-prompts-with-auto-mode) with your user's access. See the plugin's [trust model](https://github.com/anthropics/claude-plugins-official/blob/main/plugins/claude-security/SECURITY.md#trust-model).

Check that the sandbox supports the way you sign in:

* **Works in the sandbox**: your Claude Code login, your active `gcloud` account, or your provider's access key, API key, or token from environment variables
* **On Linux, [scan in a session](#scan-and-fix-your-codebase) instead**: other cloud provider sign-ins, such as an AWS profile, AWS SSO, `az login`, or Application Default Credentials

The plugin includes the command. To add it to your `PATH`, enter `/claude-security:install-cli` in Claude Code and follow what it prints.

For a scan in the sandbox, add `--provider` with the value for the provider that receives your code:

* `anthropic`: paid plan or Anthropic API
* `bedrock`: [Amazon Bedrock](/docs/en/amazon-bedrock)
* `vertex`: [Google Cloud's Agent Platform](/docs/en/google-vertex-ai), formerly Vertex AI
* `foundry`: [Microsoft Foundry](/docs/en/microsoft-foundry)

To find your value, run `claude` in your terminal, enter [`/status`](/docs/en/commands#all-commands), and look for an `API provider` row and a base URL row:

* **`API provider` row**: use the matching value for `Amazon Bedrock`, `Google Vertex AI`, or `Microsoft Foundry`. For any other provider, such as `Amazon Bedrock (Mantle)`, [scan in a session](#scan-and-fix-your-codebase).
* **Base URL row**: pass the URL too. For example, for `Anthropic base URL`, use `--provider anthropic --model-base-url https://models.example.com`. If the command refuses the URL, scan in a session.
* **Both rows absent**: if you use Claude Code through your organization, ask your administrator which value to use. Otherwise, use `anthropic`.

If you pass a base URL, your credential can go to that host. For `Anthropic base URL`, export a credential that the host issued: `ANTHROPIC_AUTH_TOKEN` for a bearer token or `ANTHROPIC_API_KEY` for an API key.

Run one of these commands in your repository, with your value in place of `<provider>` and with `--model-base-url` or `--sudo` if you need them:

* **Scan the codebase**: `claude-security --provider <provider>`
* **Scan this branch's changes**: `claude-security --provider <provider> --changes`
* **Scan with a full-screen view**: `claude-security --provider <provider> --tui`, which needs Node.js 18 or later
* **Scan on Windows**: replace `--provider` and `--model-base-url` with `--no-sandbox`, such as `claude-security --no-sandbox --changes`
* **List the other options**: `claude-security --help`

The command runs in [auto mode](/docs/en/permission-modes#eliminate-prompts-with-auto-mode), and stops if auto mode isn't available. If your Claude Code model doesn't support it, add `--model` with one that does. For any other cause, [scan in a session](#scan-and-fix-your-codebase).

## Scan pull requests in GitHub Actions

On a pull request, the plugin's GitHub Actions job scans the change, posts a review and suggested fixes, and can block the merge. It can also scan the whole repository on a schedule.

> [!WARNING]
>
> Use the job only in a repository where you trust everyone who can push. Anyone who adds text or code to a pull request's branch can steer the scan, have it run that code, and make it send model requests on the job's credential. By default, the job fails for a pull request from a fork.
>
> In a public repository, the review, the job summary, or the job's report artifact can disclose a live vulnerability. To keep findings private, [scan in your session](#scan-only-your-changes) instead.

The job can't sign in with a paid plan. To run it, you need:

* A GitHub-hosted Linux runner on GitHub.com
* [Anthropic API access](https://platform.claude.com/docs/en/get-api-key) or a [third-party provider](/docs/en/third-party-integrations)

To add the workflow and create a credential for this job alone, follow the plugin's [GitHub Actions guide](https://github.com/anthropics/claude-plugins-official/blob/main/plugins/claude-security/CI.md).

To run version 0.13.1, set this value on each `claude-security` step in your workflows:

```yaml theme={null}
uses: anthropics/claude-plugins-official/plugins/claude-security@0fbfda5a91f4adc311daca25acc99132f40f0b6e
```

With the guide's sample workflow, a draft pull request from a branch of your repository passes with no scan until you mark it ready for review. A pull request from Dependabot passes with no scan too, so review its changes yourself.

## How the plugin fits with other security tools

The Claude Security plugin is the deep-scan layer in a defense-in-depth stack, alongside the [security guidance plugin](/docs/en/security-guidance), [Code Review](/docs/en/code-review), the managed [Claude Security](https://claude.com/product/claude-security) product, and your existing scanners:

| Stage | Tool | What it covers |
| :- | :- | :- |
| In session | [Security guidance plugin](/docs/en/security-guidance) | Common vulnerabilities in code Claude writes, fixed in the same session |
| On demand, deep scan | Claude Security plugin | Multi-agent scan of a repository or diff, with independently reviewed findings and patches |
| On pull request | [Code Review](/docs/en/code-review), Team and Enterprise plans | Multi-agent correctness and security review with full codebase context |
| On pull request, deep scan | [Claude Security plugin in GitHub Actions](#scan-pull-requests-in-github-actions) | Multi-agent scan of the pull request's changes |
| Managed | [Claude Security](https://claude.com/product/claude-security), Enterprise plan | Hosted scanning that monitors connected repositories |
| In CI | Your existing static analysis and dependency scanners | Language-specific rules, supply-chain checks, and policy enforcement |

The plugin doesn't replace your existing source-code security tools. Run it alongside static analysis, dependency scanning, and code review: it reasons about your code the way a human security researcher would, which complements the deterministic checks those tools provide.

If your organization uses the managed Claude Security product, `/claude-security:hosted` shows its findings in your session. Before you use it, read the [requirements](https://github.com/anthropics/claude-plugins-official/blob/main/plugins/claude-security/README.md#findings-from-hosted-claude-security) and the [risks](https://github.com/anthropics/claude-plugins-official/blob/main/plugins/claude-security/SECURITY.md#findings-from-hosted-claude-security).

## Troubleshooting

**The `/claude-security` menu opens with a Python warning.** The plugin needs `python3` 3.9 or later on your `PATH`. When it can't find `python3` at all, the menu warns that Claude Security won't work until one is installed; when the first `python3` on your `PATH` is older, the warning names the version it found. Install Python 3, or put a newer `python3` first on your `PATH`, then start a new session.

**You may see a "safeguards flagged this message" notice when scanning on a Fable model.** The message names the model you're running. Fable's cybersecurity safety classifiers flag certain requests, and Claude Code re-runs a flagged request on an Opus model through [automatic model fallback](/docs/en/model-config#automatic-model-fallback). This is expected. When the request re-runs, the scan should still complete successfully. If the scan stops, see [Continue a stopped scan](#continue-a-stopped-scan).

## Related resources

To go deeper on the pieces this page touches:

* [Security guidance plugin](/docs/en/security-guidance): catch issues in code as Claude writes it, in the same session
* [Code Review](/docs/en/code-review): set up the PR-time multi-agent review
* [Claude Security](https://claude.com/product/claude-security): the managed service that monitors connected repositories
* [Claude Code security](/docs/en/security): how Claude Code approaches trust, permissions, and safeguards
* [Install and manage plugins](/docs/en/plugins/install): find and install other plugins from the official marketplace