# Claude Ship
Source: https://code.claude.com/docs/en/claude-ship

Meet the Claude Ship agents for GitHub pull requests: Code Review, PR Steward, and Claude Approvals

Claude Ship is a set of agents that help get your team's GitHub pull requests ready to merge:

* [Code Review](/docs/en/code-review): looks for issues such as logic errors, security vulnerabilities, and broken edge cases
* [PR Steward](/docs/en/pr-steward): works on review feedback and failing checks
* [Claude Approvals](/docs/en/approvals): checks pull requests against an approval policy that you write

Together, they can take a pull request through review, fixes, and an approval decision, so your team doesn't have to manage each step manually. Your settings and GitHub branch rules determine what merges. Claude Ship is available on [Team and Enterprise plans](#who-can-use-claude-ship).

To turn on the agents, go to [Set up Claude Ship](#set-up-claude-ship).

> [!NOTE]
>
> To get a review and fixes locally, on one of your own pull requests, run [`/ship`](/docs/en/ship-command) in Claude Code.

## Claude Ship agents

This diagram shows each agent's part in a pull request, and the parts that stay with you and GitHub:

![Diagram of a pull request with all three Claude Ship agents on: Code Review finds problems, PR Steward pushes fixes, and a fix can start another review. Claude Approvals applies your policy, and the merge follows your branch rules.](https://mintcdn.com/claude-code/gL7ZNMqlDOLl_1GR/images/claude-ship-overview.svg?fit=max\&auto=format\&n=gL7ZNMqlDOLl_1GR\&q=85\&s=a124a17e9398c54813ed77f2147a1d41)

> [!NOTE]
>
> Claude Ship uses AI and may miss bugs, security vulnerabilities, or other issues.

### Code Review finds problems

[Code Review](/docs/en/code-review) reads a change alongside the surrounding code. It posts findings as inline comments on the affected lines, ranked by severity.

### PR Steward pushes fixes

[PR Steward](/docs/en/pr-steward) works on failing checks, merge conflicts, and review comments from human reviewers and from review bots such as Code Review. It pushes commits with its fixes.

Steward is designed not to approve or merge pull requests. Use branch protection to require the approvals you want before anything merges. See [Limits on approvals and merges](/docs/en/pr-steward-security#limits-on-approvals-and-merges).

### Claude Approvals applies your policy

[Claude Approvals](/docs/en/approvals) is a check that reports who still has to approve. You write its policy file, which can set how many people have to approve changes to a path, and where Claude can post an approving review. The check blocks a merge only where you [make it a required check in GitHub](/docs/en/approvals-setup#enforce-your-policy-and-require-claude-approvals), and normally not in observe mode.

> [!WARNING]
>
> If you use GitHub auto-merge or a merge queue with a policy that doesn't require a person's approval, a change can merge without anyone acting. See [Auto-merge and merge queues](/docs/en/approvals-github-rules#auto-merge-and-merge-queues).

## Set up Claude Ship

Go to [**Organization settings > Claude Ship**](https://claude.ai/admin-settings/claude-ship) for Claude Ship's settings. You need an [Owner role](/docs/en/server-managed-settings#access-control) or the [Claude Ship Admin permission](#delegate-claude-ship-administration).

Turn on one agent at a time in one repository, in this order:

1. [Set up Code Review](/docs/en/code-review-setup)
2. [Set up PR Steward](/docs/en/pr-steward-setup). At first, set the repository to [**Manual (@claude steward)**](/docs/en/pr-steward-setup#choose-when-pr-steward-starts-in-each-repository). PR Steward has no spend limit of its own until you set one.
3. [Set up Claude Approvals](/docs/en/approvals-setup). A policy file in the repository starts it, so see [who can turn it on](/docs/en/approvals#who-can-turn-approvals-on-or-off). Start in observe mode, where the **Claude Approvals** check reports what your policy would decide. Observe mode is billed. See [what Approvals costs](/docs/en/approvals-setup#what-approvals-costs).

### If you already use Code Review

Code Review's settings moved to [**Organization settings > Claude Ship**](https://claude.ai/admin-settings/claude-ship).

Once `.claude/approvals.yml`, a Claude Approvals policy file, is on the default branch, automatic reviews normally stop on a pull request unless a matching rule names the `claude/code_review` [classifier](/docs/en/approvals-classifiers). That applies to enforced policies and in observe mode. To keep automatic reviews, [add the classifier to a rule](/docs/en/approvals-policy#advisory).

## Delegate Claude Ship administration

On the Enterprise plan, an Owner can let other members manage Claude Ship by giving them the **Claude Ship Admin** permission.

Claude Ship admins can set up and manage Code Review, PR Steward, and Claude Approvals for all repositories and view their analytics. They can't add [usage credits](#plans-and-billing) or change organization spend limits with this permission.

To make a member a Claude Ship admin, follow these steps:

**1. Create a role**

In [**Organization settings > Roles**](https://claude.ai/admin-settings/roles), add a role. Under **Admin permissions**, set **Claude Ship Admin** to **Can manage**.

Under **Capabilities**, leave on only the features that the member uses in their own work, then save.

**2. Assign the role**

In [**Groups**](https://claude.ai/admin-settings/groups), add a group with that role and the member.

**3. Change the member's role to Custom**

In [**Members**](https://claude.ai/admin-settings/members), or your identity provider if it manages roles, set the member's role to **Custom**. They lose their built-in role, such as User or Admin.

## Plans and billing

Claude Ship is for organizations on Team and Enterprise plans.

### Who can use Claude Ship

Code Review is generally available. PR Steward and Claude Approvals are in public beta. The agents aren't available to organizations with [Zero Data Retention](/docs/en/zero-data-retention) enabled, the [HIPAA configuration](/docs/en/hipaa-setup) applied, or customer-managed encryption keys. Approvals has [more limits](/docs/en/approvals#availability).

### How each Claude Ship agent is billed

Each agent is billed on token usage through your organization's [usage credits](https://support.claude.com/en/articles/12429409-extra-usage-for-paid-claude-plans), separately from your plan's included usage. Approvals bills for [classifier](/docs/en/approvals-classifiers) runs and the Code Reviews that a policy asks for.

> [!NOTE]
>
> Eligible Enterprise organizations can claim promotional Claude Ship credits. For who qualifies, the amount, and the dates, see the [credit terms](https://support.claude.com/en/articles/17603594-free-code-review-promotional-credits-for-claude-enterprise).

If you turn off usage credits in [**Organization settings > Usage**](https://claude.ai/admin-settings/usage), an agent that's on keeps running and billing your organization. To stop its charges, follow [Turn off Claude Ship](#turn-off-claude-ship).

See each agent's costs:

* [Code Review](/docs/en/code-review-costs)
* [PR Steward](/docs/en/pr-steward-setup#set-pr-steward’s-spend-limits)
* [Claude Approvals](/docs/en/approvals-setup#what-approvals-costs)

## Turn off Claude Ship

Turn off Approvals before Code Review, because a policy can start billed reviews where Code Review is off:

1. [Turn off Approvals](/docs/en/approvals-setup#turn-off-approvals)
2. [Turn off PR Steward](/docs/en/pr-steward-setup#turn-off-pr-steward)
3. [Turn off Code Review](/docs/en/code-review-setup#turn-off-code-review-or-remove-a-repository)

After you turn off the agents, the `/ship` and `/steward` commands stay on. See [how to turn them off](/docs/en/ship-command#turn-off-%2Fship-and-%2Fsteward-for-your-organization).

## Related resources

* [GitHub Actions](/docs/en/github-actions) and [GitLab CI/CD](/docs/en/gitlab-ci-cd): run Claude Code in your own CI
* [Review code locally](/docs/en/code-review-local): get a review in your terminal before you push