# Claude Tag
Source: https://code.claude.com/docs/en/claude-tag

Bring Claude into your team's Slack channels with Claude Tag and find its setup and usage documentation on claude.com.

[Claude Tag](https://claude.com/product/tag) is a Slack integration that runs `@Claude` in your team's channels as your organization's shared identity with admin-configured access. Anyone in a channel can tag `@Claude` into a thread and assign it a task. Read the [Claude Tag documentation](https://claude.com/docs/claude-tag/overview) on claude.com to set it up and start using it.

Claude Tag is available on Team and Enterprise plans.