# Code Review
Source: https://code.claude.com/docs/en/code-review

Catch bugs in GitHub pull requests with Code Review: Claude reviews each change, verifies its findings, and comments inline. For Team and Enterprise plans

With [Code Review](https://claude.com/product/code-review), Claude reviews the pull requests in your GitHub repositories. Several agents read each change alongside the surrounding code, looking for issues such as logic errors, security vulnerabilities, or broken edge cases. A verification step checks findings against the code before they're reported.

Findings appear as inline comments on the affected lines, ranked by [severity](/docs/en/code-review-pull-requests#severity-levels), with a check run on the pull request. By itself, a review doesn't approve or block the pull request. To set who has to approve based on the review's result, use a [Claude Approvals](/docs/en/approvals) policy file.

![Diagram of a review in four stages. A pull request on GitHub goes to several agents that search in parallel on Anthropic infrastructure. A verification step drops false positives, the remaining findings are deduplicated and ranked by severity, and the review posts inline comments, a summary, and a check run back on GitHub.](https://mintcdn.com/claude-code/gL7ZNMqlDOLl_1GR/images/code-review-pipeline.svg?fit=max\&auto=format\&n=gL7ZNMqlDOLl_1GR\&q=85\&s=536ed72154271e9f16d87ecc91d7d854)

> [!NOTE]
>
> Code Review uses AI to review code and may miss bugs, security vulnerabilities, or other issues. A review with no findings doesn't mean your code is error-free or secure.

To turn on Code Review, an Owner or [Claude Ship admin](/docs/en/claude-ship#delegate-claude-ship-administration) of your Claude organization follows [Set up Code Review](/docs/en/code-review-setup). To get a review another way, run [`/code-review`](/docs/en/code-review-local) in your Claude Code session on any plan, or [compare all the options](#compare-ways-to-get-a-review).

## Availability

Check these requirements before setting up Code Review:

* **Plans**: [Team and Enterprise](/docs/en/feature-availability)
* **Code hosts**: repositories hosted on GitHub, including [GitHub Enterprise Server](/docs/en/github-enterprise-server) and GitHub Enterprise Cloud with data residency. For data residency, have an Owner follow the [GitHub Enterprise Server admin setup](/docs/en/github-enterprise-server#admin-setup) and enter your enterprise's `ghe.com` hostname.
* **Data retention**: Code Review isn't available to organizations with [Zero Data Retention](/docs/en/zero-data-retention) enabled or with the [HIPAA configuration](/docs/en/hipaa-setup) applied, and isn't covered under Anthropic's Business Associate Agreement (BAA).
* **Encryption keys**: Code Review isn't yet available for organizations that use customer-managed encryption keys (CMEK).
* **Cloud providers**: you need a Claude organization on one of these plans even if your developers use Claude Code through Amazon Bedrock, Google Cloud's Agent Platform, or Microsoft Foundry

## Set up and use Code Review

Pick the page for what you need to do:

> [card] [Set up Code Review](/docs/en/code-review-setup)
>
> Check the requirements, install the Claude GitHub App, and choose repositories, a review level, and when reviews run

> [card] [Customize Code Review](/docs/en/code-review-customize)
>
> Tune what gets flagged with `REVIEW.md` and `CLAUDE.md` files in your repository

> [card] [Read and request reviews on a pull request](/docs/en/code-review-pull-requests)
>
> Read the findings and their severities, and request another review with a comment

> [card] [Troubleshoot Code Review](/docs/en/code-review-troubleshooting)
>
> Fix a review that didn't start, failed, or was skipped for budget

> [card] [Code Review costs and usage](/docs/en/code-review-costs)
>
> See how reviews are billed, estimate spend, set the monthly spend limit, and track review activity

## How reviews work

By default, Code Review focuses on correctness: bugs that would break production. To change what it flags, [add guidance files](/docs/en/code-review-customize) to your repository.

A review runs on Anthropic infrastructure in four stages:

1. **Find**: several agents examine the diff and the surrounding code in parallel.
2. **Verify**: a verification step checks the candidate findings against the code and filters out false positives.
3. **Rank**: the findings that remain are deduplicated and ranked by severity.
4. **Post**: the review posts its results on the pull request.

Each review leaves these on the pull request:

* **Findings**: inline comments on the affected lines, with a summary in the review body
* **A check run**: named **Claude Code Review**, with the findings listed in its [details](/docs/en/code-review-pull-requests#check-run-output)
* **A note in place of findings**: posted when the check run's title reads **Code review found no issues**

Code Review chooses the Claude models that reviews run on, and its admin settings don't offer a model choice. To make reviews more or less thorough, change the [review level](#review-levels).

After turning on Code Review, an Owner can change each repository's setting for [when reviews run](/docs/en/code-review-setup#set-when-reviews-run). Whichever option is set, someone with write access to the repository can comment `@claude review` on a pull request to [start a review](/docs/en/code-review-pull-requests#comment-commands).

### Review levels

The review level sets how thorough each review is, and a more thorough review costs more:

* **Quick**: a lighter pass. The fastest level, at the lowest cost.
* **Standard**: balanced depth, speed, and cost. The default level.
* **Deep**: the most thorough pass. Takes the longest and costs the most.

An Owner or Claude Ship admin [chooses one level for the organization](/docs/en/code-review-setup#set-the-default-review-level). They can override it for individual repositories, for example with Quick for a routine codebase and Deep for a critical one. For what else drives the cost of each review, see [Code Review costs and usage](/docs/en/code-review-costs).

### What a review can access

A review reaches your repository through the Claude GitHub App that an Owner or Claude Ship admin [installs during setup](/docs/en/code-review-setup#turn-on-code-review):

* **Where it runs**: on Anthropic infrastructure, in a managed environment. Reviews don't run in [self-hosted environments](/docs/en/self-hosted-environments).
* **What it reads and writes**: inside a review, access to your repository is read-only, and a review doesn't push commits. On the pull request, it posts comments and the [check run](/docs/en/code-review-pull-requests#check-run-output), resolves its own earlier comment threads, and can react to a comment command with 👀. The app itself holds a [broader permission set](/docs/en/github-actions#github-app-permissions) that other Claude features share.
* **How it examines your code**: a review works from reading the diff and the surrounding code, without building or running your code.

### Who controls a review

* **Who can start one**: where reviews run automatically, opening or pushing to a pull request can start a review, [except on drafts and forks](/docs/en/code-review-pull-requests#review-drafts-and-pull-requests-from-forks). After some pushes, Code Review [keeps the earlier result](/docs/en/code-review-pull-requests#when-a-push-keeps-the-earlier-result) instead. Only a person with write access to the repository can start one with a [comment command](/docs/en/code-review-pull-requests#comment-commands).
* **Which instructions it follows**: `REVIEW.md` from the base or default branch and [never from the pull request's own changes](/docs/en/code-review-customize#which-branch-review-md-is-read-from).

## Compare ways to get a review

The following table compares the ways to get a review by what starts one, where it runs, and who can use it:

| Option | What starts a review | Where it runs | Who can use it |
| :- | :- | :- | :- |
| [Code Review](#how-reviews-work) | Pull request activity, depending on the repository's setting, or an `@claude review` comment | Anthropic infrastructure | Organizations on a Team or Enterprise plan with GitHub repositories, once an Owner or Claude Ship admin turns it on |
| [`/code-review`](/docs/en/code-review-local) | You run the command on your branch | Your Claude Code session | Anyone, on any plan |
| [Ultrareview](/docs/en/ultrareview) | You start it from Claude Code | A cloud sandbox | Requires signing in with a claude.ai account. See [Ultrareview](/docs/en/ultrareview) for availability |
| Claude in your own CI, with [GitHub Actions](/docs/en/github-actions) or [GitLab CI/CD](/docs/en/gitlab-ci-cd) | Your pipeline's events, such as every pull request or merge request | Your own CI runners | Anyone with a Claude API key or cloud provider credentials, on GitHub or GitLab |
| Your own reviewer, as a [subagent](/docs/en/sub-agents) or [skill](/docs/en/skills) | You or Claude invoke it during a session | Wherever you run Claude Code | Anyone who writes one |

## Related resources

* [GitHub Enterprise Server](/docs/en/github-enterprise-server): use Code Review with a self-hosted GitHub instance
* [GitHub App permissions](/docs/en/github-actions#github-app-permissions): the full permission set the Claude GitHub App requests
* [How Anthropic secures its AI-native software development lifecycle](https://claude.com/blog/how-anthropic-secures-its-ai-native-software-development-lifecycle): how automated review fits as one layer of Anthropic's secure development process