# Code Review costs and usage
Source: https://code.claude.com/docs/en/code-review-costs

Estimate and cap what your organization spends on Claude Code Review: how reviews are billed through usage credits, what drives cost, and where to track usage.

[Code Review](/docs/en/code-review) has no flat per-review price. What you spend depends on the cost of each review and on how many reviews run:

* **Cost of each review**: scales with the [review level](/docs/en/code-review-setup#set-the-default-review-level), the size of the change, the complexity of the surrounding code, and how many candidate issues need verification
* **Number of reviews**: set by [how often reviews run](#how-often-reviews-run) in each repository

## Pricing

Code Review is billed on token usage through [usage credits](https://support.claude.com/en/articles/12429409-extra-usage-for-paid-claude-plans), separately from your plan's included usage. Reviews are billed to your organization, not to the developer who opened the PR or requested the review. Costs appear on your Anthropic bill regardless of whether your organization uses Amazon Bedrock, Google Cloud's Agent Platform, or Microsoft Foundry for other Claude Code features.

### How often reviews run

A repository you add from the admin page starts at **After every push**, which runs the most reviews. Each repository's [**Review runs** setting](/docs/en/code-review-setup#set-when-reviews-run) decides how many reviews a pull request gets:

* **Once after PR creation**: a review runs when the pull request is opened, reopened, or marked ready for review
* **After every push**: runs on each push, multiplying cost by the number of pushes
* **Manual (@claude review)**: no reviews on open or push

Comment commands, drafts, and pull requests from forks adjust those counts:

* **`@claude review always` in Once after PR creation or Manual mode**: [opts the PR into push-triggered reviews](/docs/en/code-review-pull-requests#comment-commands), so additional cost accrues per push after that comment
* **`@claude review always` in After every push mode**: pushes already trigger reviews, so the subscription doesn't change per-push cost
* **`@claude review`**: runs a single review without subscribing to future pushes
* **Drafts and pull requests from forks**: [automatic reviews skip both](/docs/en/code-review-pull-requests#review-drafts-and-pull-requests-from-forks), so pushes to them don't add reviews

In a repository with a [Claude Approvals](/docs/en/approvals-setup#what-approvals-costs) policy file, reviews can start that the **Review runs** setting wouldn't start, and [automatic ones can stop](/docs/en/approvals-policy#advisory).

To pay for fewer reviews where [PR Steward](/docs/en/pr-steward) pushes fixes, you can [skip Code Review on its pushes](/docs/en/pr-steward-setup#skip-code-review-on-pr-steward’s-pushes).

## Estimate your spend

Before a wide rollout, run a small pilot to estimate monthly spend from your own pull requests.

1. Set a [monthly spend limit](#limit-your-spend) for the pilot.
2. Turn on Code Review for a few representative repositories with **Review runs** set to **Once after PR creation** or **Manual (@claude review)**.
3. After several reviews have run, go to [claude.ai/analytics/code-review](https://claude.ai/analytics/code-review) and select the week or month when most of the pilot's reviews ran. In the [**Repository breakdown**](#view-usage) table, read each repository's **Avg \$/run** value, the estimated average cost, before credits, of the reviews that Claude posted.
4. Multiply that average by the number of pull requests the repository opens in a month. For **After every push**, multiply again by the typical number of pushes per pull request.

A repository's average moves with the size of its pull requests and with the review level you choose.

## Limit your spend

Code Review has no monthly spend limit of its own, including on a trial of your plan, until one is set. To set a monthly spend limit for Code Review, go to [claude.ai/admin-settings/usage](https://claude.ai/admin-settings/usage) and configure the limit for the Claude Code Review service. The limit applies to the whole organization.

Code Review skips reviews when any of these runs out:

* **Code Review spend limit**: the monthly limit you set for the Claude Code Review service. It resets at the start of the next billing period, and reviews resume sooner if you raise it.
* **Organization spend limit**: your organization's overall monthly spend limit for usage credits. Raise it on the same page.
* **Usage credits balance**: your organization's balance of usage credits. Add credits on the same page.

Code Review also skips reviews once what's left is less than the expected cost of one review. In these cases, developers see a [comment on the PR](/docs/en/code-review-troubleshooting#review-didn’t-run-and-the-pr-shows-a-budget-message).

To monitor spend, use the [analytics dashboard](#view-usage).

### Set a monthly spend limit for a repository

An Owner can set a monthly spend limit for a repository. Code Review and [PR Steward](/docs/en/pr-steward) have separate limits, and you can set either or both. Your organization's other limits still apply. Amounts are in US dollars at list price, before discounts, and spend resets on the first of each month (UTC).

Set a repository's limit in its **Edit** dialog:

1. In [**Organization settings > Claude Ship**](https://claude.ai/admin-settings/claude-ship#code-review), click **Edit** beside the repository.
2. In the **Monthly spend limit** row, click **Add limit** or **Change**.
3. Enter an amount in the **Code review** or **Steward** field.
4. Click **Save**.

To set one default limit for all your repositories, use the **Monthly spend limit per repository** row under the **Repositories** table. Each repository gets the full amount. If you also set a limit on a specific repository, that limit overrides the default.

To remove a repository's limit, clear its field and click **Save**. The default limit then applies, if you set one.

Code Review and PR Steward handle their limits differently:

* **Code Review**: [skips paid reviews](/docs/en/code-review-troubleshooting#review-didn’t-run-and-the-pr-shows-a-budget-message) once too little is left for one
* **PR Steward**: [pauses or stops, and can spend past the limit first](/docs/en/pr-steward-setup#set-pr-steward’s-spend-limits)

## View usage

Go to [claude.ai/analytics/code-review](https://claude.ai/analytics/code-review) to see Code Review activity across your organization.

| Section | What it shows |
| :- | :- |
| PRs reviewed by Code Review | Daily count of pull requests reviewed over the selected time range |
| Code Review cost | Code Review spend so far this month |
| Code Review feedback | Count of review comments that were auto-resolved because a developer addressed the issue |
| Code Review findings | Daily count of [findings by severity level](/docs/en/code-review-pull-requests#severity-levels), from reviews Claude posted over the selected time range |
| Repository breakdown | Per-repo counts of PRs reviewed, comments resolved, and review runs, with estimated cost and a per-PR view |

The Code Review cost card shows an amount only when the current month is selected. Cost figures in analytics can differ from your invoice. Repository breakdown costs are estimated at list price, before any discounts or credits, and cover only reviews that Claude posted on a pull request. For invoice-accurate spend, refer to your Anthropic bill.

## Related resources

* [Set up Code Review](/docs/en/code-review-setup): where to choose the review level and when reviews run in each repository
* [Read and request reviews on a pull request](/docs/en/code-review-pull-requests): the comment commands, pull requests from forks, and the budget message developers see when a review is skipped
* [Code Review](/docs/en/code-review): what a review checks and what it posts
* [Manage costs effectively](/docs/en/costs): spend controls and usage tracking for the rest of Claude Code