# Customize Code Review
Source: https://code.claude.com/docs/en/code-review-customize

Tune what Code Review flags on your pull requests with REVIEW.md and CLAUDE.md: recalibrate severity, skip paths, add checks, and see which copy applies.

You can change what [Code Review](/docs/en/code-review) flags on your repository by committing instructions to it. This is how you cut nit volume, stop comments on generated files, or add a rule your team cares about. Put the instructions in one of these files:

* **`CLAUDE.md`**: [project instructions](/docs/en/memory) that Claude Code reads for every task, reviews included. Code Review also reads [`AGENTS.md` files](#use-claude-md-for-project-wide-rules).
* **`REVIEW.md`**: instructions for reviews alone. Use it to say what your team wants flagged, at what severity, and what to skip.

Add `REVIEW.md` at your repository root and merge it. Then [protect your default branch](#which-branch-review-md-is-read-from).

> [!NOTE]
>
> To change how thorough reviews are or when they run, ask an Owner to change the [review level](/docs/en/code-review-setup#set-the-default-review-level) or the [**Review runs** setting](/docs/en/code-review-setup#set-when-reviews-run).

## Use CLAUDE.md or AGENTS.md for project-wide rules

Put project-wide rules in your repository's `CLAUDE.md` or [`AGENTS.md`](/docs/en/memory#agents-md) files. When a change clearly breaks one of their rules, Code Review can flag it at whichever [severity level](/docs/en/code-review-pull-requests#severity-levels) fits the issue.

A review reads the `CLAUDE.md` at your repository root and the `CLAUDE.md` files in the parent directories of each changed file. You can put an `AGENTS.md` in the same directories, with or without a `CLAUDE.md` there.

## Use REVIEW.md for review-only rules

`REVIEW.md` is a file at your repository root that tailors Code Review to your repository. On a [protected branch](#what-a-review-reads-for-each-branch-setup), you can also add a `REVIEW.md` in [most subdirectories](#when-a-subdirectory-review-md-doesnt-apply) to add checks for changes under that subdirectory, on top of the root file.

The agents that find issues and the agents that verify them receive its contents as your repository's review instructions, alongside Code Review's default review guidance. The step that writes the final review consults it before settling severity and writing the summary.

This example layout has a root file and one subdirectory file:

```text theme={null}
your-repo/
├── REVIEW.md            # Root file
├── services/
│   └── billing/
│       └── REVIEW.md    # Adds checks for changes under services/billing/
└── src/
```

Before you rely on a subdirectory file, protect your default branch and check [what a review reads for your branch setup](#what-a-review-reads-for-each-branch-setup).

> [!NOTE]
>
> The local [`/code-review` command](/docs/en/code-review-local) also follows your root `REVIEW.md`, in Claude Code v2.1.333 or later. For subdirectory files, see [What the review reads and edits](/docs/en/code-review-local#what-the-review-reads-and-edits).

### When a subdirectory REVIEW.md doesn't apply

If a `REVIEW.md` is in or below a subdirectory named in this list, Code Review skips it. Each name matches a whole subdirectory name at any depth, ignoring case, so `Tests` matches and `integration-tests` doesn't:

* **Tests**: `test`, `tests`, `__tests__`, `testdata`, `fixtures`, `__fixtures__`, `golden`, `corpus`, `snapshots`, `__snapshots__`
* **Examples**: `example`, `examples`, `sample`, `samples`, `demo`, `demos`
* **Generated code**: `generated`
* **Third-party code**: `vendor`, `third_party`, `third-party`, `thirdparty`, `node_modules`, `bower_components`, `external`, `extern`, `deps`, `godeps`, `pods`, `carthage`, `site-packages`, `contrib`

Put checks for those subdirectories in the root `REVIEW.md`, or in a parent subdirectory's `REVIEW.md` that Code Review reads.

For the paths a pull request changes, keep the subdirectory `REVIEW.md` files within 150,000 bytes in total, apart from the root file. If the [check run](/docs/en/code-review-pull-requests#check-run-output) reports that some of them didn't fit, shorten the files.

### Example REVIEW.md

This `REVIEW.md` recalibrates severity for a backend service, caps nits, skips generated files, and adds repo-specific checks.

```markdown theme={null}
# Review instructions

## What Important means here

Reserve Important for findings that would break behavior, leak data,
or block a rollback: incorrect logic, unscoped database queries, PII
in logs or error messages, and migrations that aren't backward
compatible. Style, naming, and refactoring suggestions are Nit at
most.

## Cap the nits

Report at most five Nits per review.

## Do not report

- Anything CI already enforces: lint, formatting, type errors
- Generated files under `src/gen/` and any `*.lock` file
- Test-only code that intentionally violates production rules

## Always check

- New API routes have an integration test
- Log lines don't include email addresses, user IDs, or request bodies
- Database queries are scoped to the caller's tenant
```

### Choose what to write in REVIEW.md

Write `REVIEW.md` in freeform Markdown to change what a review finds and reports. It doesn't change the format of the review. Find the problem you're seeing, then add an instruction like the one shown. The [example](#example-review-md) uses the first four.

* **The wrong things are marked Important**: redefine what 🔴 Important means for your repository. The default calibration targets production code, and a docs repository, a config repository, or a prototype might want a much narrower definition. State which classes of finding are Important and which are Nit at most. You can also escalate, for example treating any `CLAUDE.md` violation as Important.
* **Too many nits**: cap how many 🟡 Nit comments a single review posts. A cap like "report at most five nits" keeps reviews actionable.
* **Comments on generated files or on what CI already checks**: list paths and finding categories where Claude should skip findings. Common candidates are generated code, lockfiles, and vendored dependencies, along with anything your CI already enforces like linting or spellcheck. For paths that warrant some review but not full scrutiny, set a higher bar instead: "in `scripts/`, only report if near-certain and severe."
* **A team rule isn't being checked**: add rules you want flagged on every pull request, like "new API routes must have an integration test."
* **Findings that turn out to be wrong**: require evidence before a class of finding is posted. For example, write "behavior claims need a `file:line` citation in the source, not an inference from naming."

Some of these instructions [need the root file on a protected default branch](#which-branch-review-md-is-read-from).

Keep `REVIEW.md` to instructions that change review behavior, and leave general project context in `CLAUDE.md`.

### Include other files in REVIEW.md

You can split review instructions across several files and pull them into your root `REVIEW.md`. Use this when `REVIEW.md` grows long or when you already keep review rules in another file.

To include a file, add a line to the root `REVIEW.md` with only `@` and the file name on it. Code Review puts the file's contents in place of that line, so they apply as part of `REVIEW.md`. In this example, the root file gives one instruction of its own and then includes two rule files:

```markdown theme={null}
# Review instructions

Report at most five Nits per review.

@review-security.md
@review-api.md
```

Save the included files at the repository root, beside `REVIEW.md`:

```text theme={null}
your-repo/
├── REVIEW.md
├── review-security.md
└── review-api.md
```

Code Review includes the files when it reads `REVIEW.md` from a protected branch, so check [which branch a review reads for your repository](#what-a-review-reads-for-each-branch-setup):

* **Protected branch**: Code Review puts the included file in place of its `@` line
* **Unprotected default branch**: the `@` line stays in `REVIEW.md` as plain text. If the pull request changes the file the line names, the line is left out.

When a review doesn't apply an included file, check each of these:

* **Location**: move the file to the repository root. Except for a [skill file](#include-a-skill-file), a path into a subdirectory such as `@docs/review-rules.md` isn't included.
* **Name**: match the file name exactly, including case, and use a name without spaces. A line whose name matches no file beside `REVIEW.md` stays in `REVIEW.md` as plain text, and the check run doesn't report it as a skipped include.
* **One level**: list every file in the root `REVIEW.md`. An `@` line in an included file or in a subdirectory `REVIEW.md` stays as plain text ([skill files differ](#include-a-skill-file)), and a Markdown link to another file isn't an include.
* **Limits**: include at most eight different files, and keep `REVIEW.md` and the files it includes under 150,000 bytes combined. A file that would reach the byte limit is skipped whole, not cut short. The check run reports how many include lines it skipped for either limit.
* **Links**: keep Markdown links at 64 or fewer across `REVIEW.md` and the files it includes. Links to `http`, `https`, or `mailto` addresses and to `#` anchors don't count, and neither do links in a [skill file](#include-a-skill-file). Past that limit, the review skips your whole root `REVIEW.md`, not only the included files. The check run then [says the instructions weren't applied](/docs/en/code-review-troubleshooting#the-check-run-mentions-review-md).
* **Merged copy**: merge the included file into the [branch `REVIEW.md` is read from](#which-branch-review-md-is-read-from). The review reads both from the same commit, never from the pull request's own changes.

### Include a skill file

To have reviews follow guidance you keep in a [skill](/docs/en/skills), include the skill's `SKILL.md` in your root `REVIEW.md`.

Add `@` and the path to `SKILL.md`, in the form `.claude/skills/<folder>/SKILL.md`, on a line of its own:

```markdown theme={null}
# Review instructions

Report at most five Nits per review.

@.claude/skills/api-review/SKILL.md

Treat any change under `migrations/` as Important.
```

Protect the [branch that `REVIEW.md` is read from](#which-branch-review-md-is-read-from), because Code Review includes a skill file only when it reads `REVIEW.md` from a protected branch. The skill file counts toward the limits of eight files and 150,000 bytes, and has its own limit of 30,000 bytes.

#### Write a skill line that Code Review includes

For Code Review to include the skill from an `@` line, follow these rules:

* **Path**: write the path as `.claude/skills/<folder>/SKILL.md` from the repository root, with the skill's folder directly under `skills/`. Unlike a file name at the root, a path of this form that matches no file is skipped and counted.
* **Source**: to use guidance from any other file under `.claude/`, or from a [bundled, personal, or plugin skill](/docs/en/skills#where-skills-live), copy it into a file beside `REVIEW.md`
* **File**: commit `SKILL.md` as a regular text file. If the file or a folder in its path is a symbolic link, replace the link with a copy.
* **Size**: keep `SKILL.md` at 30,000 bytes or less, frontmatter included
* **Count**: write at most eight skill lines. If you repeat a line, it counts again toward the eight.
* **Folder name**: use a name without spaces. A line with a space in its path stays in `REVIEW.md` as plain text, and the check run doesn't report it as a skipped include.
* **Blocks in `REVIEW.md`**: keep the `@` line out of code fences. Close every HTML comment and every `<pre>`, `<script>`, `<style>`, or `<textarea>` block above it.

When Code Review skips a skill line for breaking the File, Size, Count, or Blocks rule, the check run's [message about skipped include lines](/docs/en/code-review-troubleshooting#the-check-run-mentions-review-md) counts it. The message appears only when the review applies `REVIEW.md` from a protected branch.

#### Check what a review gets from a skill

Check your skill against the list below, because a review gets only the body of `SKILL.md` from an included skill.

* **Frontmatter**: repeat in the body anything a review needs from the [frontmatter](/docs/en/skills#frontmatter-reference), for example the conditions that `description` gives for using the skill
* **Injected commands**: write out what a [`!` command](/docs/en/skills#inject-dynamic-context) would supply. Code Review doesn't run the command, and replaces the whole line or block that holds it with a placeholder.
* **Substitutions**: replace `$ARGUMENTS` and other [substitutions](/docs/en/skills#available-string-substitutions) with fixed text, because a review leaves them as written
* **Supporting files**: copy what a review needs from scripts, linked files, or `@file` references into `SKILL.md`
* **Exclusions and Nit caps**: write instructions that exclude findings or cap Nits in `REVIEW.md` or a file beside it, not in the skill. Code Review doesn't accept a skill's text as the reason for either.
* **Links to repository files**: state in words what a link or `@file` reference points to. The review sees the path as plain text or as a placeholder.

If you edit the skill's `!` commands, `$ARGUMENTS`, or links, you also change how it works in Claude Code. If your team relies on those, copy the guidance into a file beside `REVIEW.md` and include that file in place of the skill.

#### Characters that Code Review changes in skill text

Code Review changes some characters in the skill's text, so your code samples reach a review in the form below.

```text theme={null}
In SKILL.md:       Use `items[0]`, never `List<String>`.
The review reads:  Use ˋitems(0)ˋ, never ˋList< String>ˋ.

In SKILL.md:       Run `ps | grep api` and ask @alice.
The review reads:  Run ˋps ¦ grep apiˋ and ask @ alice.
```

State any rule that depends on those characters in words too.

### Which branch REVIEW.md is read from

Code Review reads `REVIEW.md` from the pull request's base branch or from the default branch, never from the pull request's own changes. To change review behavior, merge the `REVIEW.md` change first.

Keep `REVIEW.md` on your default branch and protect that branch. When a review reads the copy on a protected default branch, it honors these instructions from the root file:

* Lowering a finding's severity
* Excluding paths, files, or classes of issue
* Capping nit comments

Write exclusions and Nit caps in `REVIEW.md` or a file beside it, not in an [included skill](#include-a-skill-file).

#### What counts as branch protection

Code Review counts these settings as protection:

* **Default branch**: a classic branch protection rule or a ruleset
* **Any other branch**: a ruleset only

For a ruleset to count, turn on one of these rules:

* **Restrict updates**
* **Require a pull request before merging**, with at least one required approval. On branches other than the default, also dismiss approvals on a new push or require approval of the last push.

#### What a review reads for each branch setup

The following table shows which copy of `REVIEW.md` and which files a review reads for each branch protection setup.

| Branch protection | Copy read | Files read |
| :- | :- | :- |
| The default branch is protected, and the pull request targets it or targets a branch no ruleset protects | Default branch | Root file, the files it includes, and [most subdirectory files](#when-a-subdirectory-review-md-doesnt-apply) |
| The pull request targets another branch that a ruleset protects | That base branch | Root file, the files it includes, and [most subdirectory files](#when-a-subdirectory-review-md-doesnt-apply) |
| The default branch isn't protected, and the base branch has no protection rule of either kind | Default branch | Root file |
| Code Review can't confirm the protection settings. This includes an unprotected default branch with a base branch that has only a classic rule | None | None |

If the check run mentions `REVIEW.md`, see [The check run mentions REVIEW.md](/docs/en/code-review-troubleshooting#the-check-run-mentions-review-md).

## Related resources

* [Code Review](/docs/en/code-review): what the service is and how a review runs
* [Read and request reviews on a pull request](/docs/en/code-review-pull-requests#severity-levels): what each severity level means and how findings appear
* [Set up Code Review](/docs/en/code-review-setup): the review level and when reviews run, which an Owner sets
* [Review locally with `/code-review`](/docs/en/code-review-local): the `/code-review` command, its arguments, and effort levels
* [Measure reviews with `/eval-builder`](/docs/en/eval-builder): score the local `/code-review` command on your past bugs, and compare scores after a root `REVIEW.md` change
* [Memory](/docs/en/memory): how `CLAUDE.md` files work across Claude Code