# Review locally with /code-review
Source: https://code.claude.com/docs/en/code-review-local

Run `/code-review` in a Claude Code session to find bugs in your branch's changes, point the review at a pull request or path, and have Claude apply the fixes.

`/code-review` is a command you type at the Claude Code prompt, in the session where you're working. Claude reviews the changes on your branch, looks for correctness bugs, and reports what it found in your conversation.

The command works on any plan. The review runs in your own session, so it counts toward your plan's usage or API billing the same way the rest of the session does.

> [!NOTE]
>
> To have every pull request in a repository reviewed automatically on GitHub, see [Code Review](/docs/en/code-review), a managed service that an Owner or [Claude Ship admin](/docs/en/claude-ship#delegate-claude-ship-administration) turns on.

`/review` is an alias of `/code-review`.

**1. Run /code-review**

Run the command:

```text theme={null}
/code-review
```

With no target, the review covers the changes on your current branch. To point the review at a pull request, another branch, a path, or a range of commits instead, see [Choose what to review](#choose-what-to-review).

You can also add flags:

* `--fix`: also asks Claude to apply the findings to your working tree after the review. Its edits go through your [permission mode](/docs/en/permission-modes).
* `--comment`: posts the findings on a GitHub pull request as inline comments, or on a [GitLab merge request](#post-findings-to-a-gitlab-merge-request) as a single note

**2. Keep working**

In a terminal session, the review runs as a background [subagent](/docs/en/sub-agents) with its own context window, so it doesn't fill your conversation. The findings arrive in your conversation when the review completes.

**3. Act on the findings**

Ask Claude to fix what the review found. With `--fix` or `--comment`, Claude applies or posts the findings as part of the review, and you may be asked to approve its edits.

## Choose what to review

To review something other than your current branch, type a target after the effort level and any flags. Claude receives that text as the review target. A target can be a pull request number, a branch name, a file path, or a Git revision range.

The following table shows what to type for common targets:

| To point the review at | Type |
| :- | :- |
| Your current branch and uncommitted changes | `/code-review` |
| Your last 15 commits | `/code-review HEAD~15..HEAD` |
| One branch against another | `/code-review main...my-feature` |
| A single commit, where `abc1234` is the commit's hash | `/code-review abc1234^..abc1234` |
| A pull request by number | `/code-review 1234` |
| A file or directory path | `/code-review src/auth` |

With no target, `/code-review` reviews your branch's commits ahead of your `origin` remote's default branch, plus your uncommitted changes to tracked files. These cases change which commits it reviews:

* **Branch stacked with Graphite or git-town**: Claude Code v2.1.347 or later compares against the parent branch when it detects the stack.
* **Any other case, on Claude Opus 5 at `medium` or `high` [effort](#tune-effort-and-arguments)**: the review compares against your branch's upstream, so it skips commits you already pushed there.
* **Fork with a remote named `upstream`, on any other model or effort level**: Claude Code v2.1.359 or later can compare against that remote to skip commits already there.

To review the whole branch, pass a target such as `main...my-feature`.

With `ultra`, Claude Code reads the target differently, as [Text after the effort level and flags](#text-after-the-effort-level-and-flags) describes.

## What the review reads and edits

Check these before you run a review, especially with `--fix`:

* **Edits**: without `--fix`, the review's instructions ask Claude for a report only. With `--fix`, they also ask it to apply the findings to your working tree. Either way, any edit goes through your permission mode.
* **Rewinding**: a background review applies its `--fix` edits outside your session's [checkpoints](/docs/en/checkpointing#subagent-edits-not-restored). After one, `/rewind` restores only the files Claude had already edited in your conversation. The review's edits to other files stay, so use git to revert them. When the review [runs in the foreground](#run-in-the-foreground), it edits your working tree during your own turn, so `/rewind` restores its edits as usual.
* **`CLAUDE.md`**: the review follows your `CLAUDE.md`, including in a non-interactive `-p` run.
* **Root `REVIEW.md`**: the review follows the root [`REVIEW.md`](/docs/en/code-review-customize#use-review-md-for-review-only-rules) from your `origin` remote's default branch, as of your last fetch. Requires Claude Code v2.1.333 or later.
* **Subdirectory `REVIEW.md` files**: when you pass a commit range or omit the [target](#choose-what-to-review), the review also follows the default branch's `REVIEW.md` files in [most subdirectories](/docs/en/code-review-customize#when-a-subdirectory-review-md-doesnt-apply) with committed changes. Requires Claude Code v2.1.334 or later.

## How findings are reported

Claude reports the findings as text in the reply in both of these runs:

* In a terminal session, where `/code-review` runs the review as a [forked subagent](/docs/en/skills#run-skills-in-a-subagent)
* In a `-p` run with text or JSON output

In a host application that requests the findings list, such as the [desktop app](/docs/en/desktop#review-your-code), Claude reports the review's findings through the [`ReportFindings` tool](/docs/en/tools-reference) instead. A host request applies at every effort level. When Claude fixes reported findings later in the session, it reports them again. Claude Code then marks each finding in the updated findings list as fixed, skipped, or no change needed.

A finding can have one of these severities, from most to least severe:

| Severity | Meaning |
| :- | :- |
| Important | A bug that should be fixed before merging, because the reviewed change adds it or makes it worse |
| Pre-existing | A bug already in the codebase that the change leaves as it was |
| Nit | A minor issue worth fixing: code that breaks a `CLAUDE.md` rule, or a bug that harms nobody, such as a misleading log message |

### Show nits and pre-existing bugs

Below `max` [effort](#tune-effort-and-arguments) on [Fable models](/docs/en/model-config#work-with-fable) and Claude Opus 5.5 or later, `/code-review` hides pre-existing bugs and minor issues called nits by default. To include those findings, run `/code-review --include-nits --include-pre-existing`. This default applies in the terminal, and from Claude Code v2.1.347 with [`claude -p`](/docs/en/headless) and the [Agent SDK](/docs/en/agent-sdk/overview). From v2.1.348, it also applies in the [VS Code extension](/docs/en/vs-code), the [desktop app](/docs/en/desktop), and [cloud sessions](/docs/en/claude-code-on-the-web).

A nit or pre-existing bug still appears if Claude marks it as a security problem or a [`REVIEW.md`](/docs/en/code-review-customize#use-review-md-for-review-only-rules) violation. In a `claude -p` run with text or JSON output, Claude marks these findings in the reply text with a `category` of `security` or `review-md`.

## Tune effort and arguments

Beyond `--fix` and `--comment`, the command takes these flags:

* `--post`: on an `ultra` cloud review of a `github.com` pull request, preselects posting the finished findings to the PR in the launch dialog. See [Post findings to the pull request](/docs/en/ultrareview#post-findings-to-the-pull-request). Requires Claude Code v2.1.227 or later.
* `--max-findings <n>`, `--max-findings all`, or `--max-findings default`: reports up to `n` findings in place of the review's usual limit, or lifts the limit with `all`. If the review reports through the `ReportFindings` tool, it reports at most 32. Later reviews reuse the value you typed until you pass `--max-findings default`, but a value passed in a non-interactive `-p` run isn't remembered. Requires Claude Code v2.1.288 or later.
* `--include-nits` and `--include-pre-existing`: show the [nits and pre-existing bugs](#show-nits-and-pre-existing-bugs) that a review hides by default. Pass one or both. Requires Claude Code v2.1.339 or later.

Pass an [effort level](/docs/en/model-config#adjust-effort-level) to trade coverage for confidence. At `low`, the review reports the findings it's most confident in, so you see fewer false positives. From `medium` through `max`, the review broadens coverage.

When you don't type a level, the review reuses the last level from `low` through `max` you typed, even in an earlier session. Claude Code shows a notice such as `Reusing high effort, the level you typed last time`. These rules decide which level a run uses:

* **Typing a level**: a level you type, like `/code-review high`, changes what later runs reuse
* **Non-interactive runs**: a level you pass in a non-interactive `-p` run doesn't update the remembered level
* **`ultra`**: the review neither uses nor updates the remembered level
* **No level ever typed**: the review uses the session's current effort

### Post findings to a GitLab merge request

When you pass `--comment` for a GitLab merge request, Claude Code posts the findings through GitLab's `glab` CLI. Requires Claude Code v2.1.257 or later. When `glab` isn't installed, Claude prints the findings in the terminal instead.

Pass the merge request as its URL or a `!123` reference. Claude Code treats a bare number or branch name as a merge request only when the checkout's origin is on `gitlab.com`. On a self-managed GitLab instance, pass the URL or `!123` form.

### Text after the effort level and flags

After the effort level and flags, Claude Code reads the rest of the line as the review target. The `ultra` argument changes that reading:

* **With `ultra`**: Claude Code reads a single word as a base branch or PR number. Longer text that doesn't name a branch or PR becomes [a note attached to the review](/docs/en/ultrareview#pass-a-request-in-plain-words). `/code-review ultra check my auth changes` reviews your current branch, and Claude relates the findings to your note.
* **Without `ultra`**: everything left is the review target, even when it starts with another command name. `/code-review /fix-issue 123` reviews with `/fix-issue 123` as target text instead of loading `/fix-issue` as a second [stacked skill](/docs/en/skills#stack-several-skills-in-one-message).

## Run in the foreground

To make the review run in the foreground, do one of these:

* Run it in non-interactive mode, with the `-p` flag or the Agent SDK. Claude Code waits for a local review and includes the findings in the response. For a cloud review, see [Run ultrareview non-interactively](/docs/en/ultrareview#run-ultrareview-non-interactively).
* Set [`CLAUDE_CODE_DISABLE_BACKGROUND_TASKS`](/docs/en/env-vars) to `1`, which also turns off other background task features
* Run `/code-review` again while an earlier review is still in progress

## Let Claude start the review

Claude can start `/code-review` on its own, without you typing the command:

* **When you ask in plain language**: ask Claude to review your changes and it can run the skill
* **From a scheduled task**: a [session-scoped scheduled task](/docs/en/scheduled-tasks) with `/code-review` as its prompt runs the review

A session-scoped scheduled task never launches the [cloud review](#escalate-to-ultrareview), so schedule `/code-review` without the `ultra` argument.

To stop both Claude and scheduled tasks from starting the review while keeping `/code-review` available for you to type, add a [`skillOverrides`](/docs/en/skills#override-skill-visibility-from-settings) entry to a [settings file](/docs/en/settings#where-settings-live) such as `~/.claude/settings.json`:

```json theme={null}
{
  "skillOverrides": {
    "code-review": "user-invocable-only"
  }
}
```

## Escalate to ultrareview

`/code-review ultra --fix` runs the deeper [ultrareview](/docs/en/ultrareview) in the cloud, then asks Claude to apply its findings to your working tree when they arrive back in your session.

Ultrareview uses its own scope:

* **What it compares**: your current branch against the repository's default branch, plus uncommitted and staged changes in the working tree
* **Sensitive files**: for uncommitted changes to files named like credentials or keys, such as `.env` and `*.tfvars` files, Claude Code follows the rules for [uploading a local repository to a cloud session](/docs/en/claude-code-on-the-web#send-local-repositories-without-github)
* **A different base**: pass a branch name, such as `/code-review ultra develop`, to compare against a different base

When the target is a `github.com` pull request, you can have Claude [post the finished findings to the PR](/docs/en/ultrareview#post-findings-to-the-pull-request) as a comment from your GitHub account. Requires Claude Code v2.1.227 or later.

> [!NOTE]
>
> Ultrareview requires authentication with a claude.ai account, among [other requirements](/docs/en/ultrareview#requirements). You can't run it if your organization has enabled Zero Data Retention, has the [HIPAA configuration](/docs/en/hipaa-setup) applied to Claude Code and Cowork, or uses [customer-managed encryption keys](https://platform.claude.com/docs/en/manage-claude/cmek) (CMEK). To review your changes locally, run `/code-review`.
>
> Ultrareview isn't available on Amazon Bedrock, Google Cloud's Agent Platform, or Microsoft Foundry. If you run `/code-review ultra` on those providers, Claude Code runs a local review in your session instead.

To run a cloud review from a script or CI job, use the [`claude ultrareview` subcommand](/docs/en/ultrareview#run-ultrareview-non-interactively), which waits for the findings and prints them to stdout.

## Measure reviews with `/eval-builder`

To find out which of your repository's past bugs `/code-review` catches, or to test a `REVIEW.md` change before you merge it, run [`/eval-builder`](/docs/en/eval-builder).

## Change or build on the review

`/code-review` is a [bundled skill](/docs/en/skills#bundled-skills): its instructions are built into Claude Code, so there is no `SKILL.md` file on disk to open or edit. To give reviews project rules to follow, add them to a [`REVIEW.md` file](#what-the-review-reads-and-edits). To go further, start from one of these pages:

* **Replace the command**: write a project or personal skill named `code-review` to replace `/code-review`. See [Resolve skills that share a name](/docs/en/skills#resolve-skills-that-share-a-name).
* **Build your own reviewer**: write a reviewer [subagent](/docs/en/sub-agents) or a review [skill](/docs/en/skills)
* **Use a neighboring command**: [`/simplify`](/docs/en/commands#all-commands) reviews for cleanup only and applies its fixes, and [`/verify`](/docs/en/skills#run-and-verify-your-app) runs your app to confirm a change works

## Related resources

* [Code Review](/docs/en/code-review): the managed service that reviews every pull request on GitHub for your organization
* [Ultrareview](/docs/en/ultrareview): setup, limits, and cost of the deeper cloud review
* [Commands](/docs/en/commands): the one-line reference for `/code-review`, `/review`, `/simplify`, and `/verify`
* [Skills](/docs/en/skills): how bundled skills work and how to write your own