# Read and request reviews on a pull request
Source: https://code.claude.com/docs/en/code-review-pull-requests

Read Code Review findings on your GitHub pull request, respond to or dismiss them, and request a review with `@claude review`.

Code Review is a managed service that your Claude organization turns on for a set of GitHub repositories. Once it's on, Claude reviews pull requests in those repositories. It posts its findings as inline comments, a summary in the review body, and a check run named **Claude Code Review**. An Owner or [Claude Ship admin](/docs/en/claude-ship#delegate-claude-ship-administration) controls [when reviews run](/docs/en/code-review-setup#set-when-reviews-run) and [how thorough they are](/docs/en/code-review-setup#set-the-default-review-level) for each repository.

By itself, a review doesn't approve or block your pull request. If a repository has a [Claude Approvals](/docs/en/approvals#keep-automatic-code-reviews) policy file, the policy can use a review's result to decide who has to approve. It can also change which pull requests get an automatic review.

> [!NOTE]
>
> If your plan doesn't include Code Review, you can still have Claude review your branch from a Claude Code session: see [Review locally with `/code-review`](/docs/en/code-review-local).

## Severity levels

Claude marks each finding with one of three severity levels:

| Marker | Severity | Meaning |
| :- | :- | :- |
| 🔴 | Important | A bug that should be fixed before merging |
| 🟡 | Nit | A minor issue worth fixing |
| 🟣 | Pre-existing | A bug that was in the codebase before this PR |

When the review recorded its reasoning, a finding has a collapsed **Why this was flagged** section. Expand it to read why Claude flagged the issue and how it verified the problem.

To change what Claude flags in your repository or how it ranks severity, see [Customize Code Review](/docs/en/code-review-customize).

## Respond to findings

To clear a finding, resolve its thread or push a fix.

* **Dismiss it**: resolve the thread yourself on GitHub. If your pull request has a **Claude Approvals** check, that check [may not count your resolve](/docs/en/approvals-troubleshooting#approvals-doesn’t-pass-after-you-resolve-a-review-thread).
* **Fix the issue**: change the code and push. The next review of the pull request resolves its earlier thread when it judges the issue fixed.
  * **With [PR Steward](/docs/en/pr-steward#what-pr-steward-fixes) on the pull request**: it can push its own fix for an Important finding, so pull the branch before you start.
* **Explain or disagree**: reply to the comment. The thread stays open after you reply. The next review of the pull request reads the replies on its earlier findings, and can resolve the thread or post one follow-up reply. If the same kind of finding keeps coming back, ask a maintainer to add a rule to [`REVIEW.md`](/docs/en/code-review-customize#choose-what-to-write-in-review-md).

To request a new review, comment `@claude review` as a [top-level pull request comment](#comment-commands).

You can merge with findings still open, unless your repository's own rules block the merge. If its branch protection [requires conversation resolution](https://docs.github.com/en/repositories/configuring-branches-and-merges-in-your-repository/managing-protected-branches/about-protected-branches#require-conversation-resolution-before-merging), resolve each finding's thread before you merge.

## Check run output

Open the pull request's **Checks** tab and select **Claude Code Review** to see the findings in one table sorted by severity, including any finding whose inline comment GitHub rejected:

| Severity | File:Line | Issue |
| - | - | - |
| 🔴 Important | `src/auth/session.ts:142` | Token refresh races with logout, leaving stale sessions active |
| 🟡 Nit | `src/auth/session.ts:88` | `parseExpiry` silently returns 0 on malformed input |

A finding that has a line but wasn't posted as an inline comment appears as an annotation in the **Files changed** tab, on the lines concerned. Important findings show in red, nits in yellow, and pre-existing bugs in gray.

The check run concludes as neutral, or as skipped after some pushes that [keep the earlier result](#when-a-push-keeps-the-earlier-result). GitHub counts both as passing for a required check. For missing findings or reviews, see [Troubleshoot Code Review](/docs/en/code-review-troubleshooting).

### When a push keeps the earlier result

If the check run has one of these titles after you push, Code Review kept the result of an earlier review instead of starting a new one:

* **Code review skipped — no new changes**: no [Important](#severity-levels) finding from the earlier review is still open, so you don't need a new review
* **Code review not repeated — earlier findings still open**: to start a new review, push a fix for an open Important finding, or [resolve its thread](#respond-to-findings) and push again. If Claude Approvals reopens the thread, the title stays after your next push. Push a fix, or ask someone [whose resolve counts](/docs/en/approvals-policy#findings) to resolve it, then push again.

On github.com, Code Review can keep a result when both of these hold:

* The pull request still adds and removes the same lines, as after an empty commit, a clean merge of the base branch, or a clean rebase
* Nobody has resolved an Important finding's thread since that review

To get a new review anyway, comment [`@claude review`](#comment-commands) or click **Re-run** on the check run.

### Read the result from a script

To gate a merge or post a summary from your own CI, read the count of findings at each [severity level](#severity-levels) from the `Claude Code Review` check run. The first line of its Details text, the severity line, is an HTML comment that contains the counts as JSON.

The `normal` key counts Important findings, two in this example:

```text theme={null}
<!-- code-review-severity: {"nit":1,"normal":2,"pre_existing":0} -->
```

If you write your own parser, take the counts from the first line only, because later lines can include file names from the pull request.

Use the [GitHub CLI](https://cli.github.com) to find the check run's ID, read its counts, and act on them:

**1. Find the check run ID**

From your shell, list the commit's check runs and take the `id` of the `Claude Code Review` run. Replace `OWNER` and `REPO` with your repository owner and name, and `<commit-sha>` with the pull request's head commit:

```bash theme={null}
gh api repos/OWNER/REPO/commits/<commit-sha>/check-runs --jq '.check_runs[] | {id, name}'
```

If the commit has had more than one `Claude Code Review` run, such as after a **Re-run**, GitHub lists only the newest.

**2. Read the severity counts**

Read the counts from the check run's `output.text` field, which holds the Details text. Replace `CHECK_RUN_ID` with the ID:

```bash theme={null}
gh api repos/OWNER/REPO/check-runs/CHECK_RUN_ID --jq '
  (.output.text | split("\n") | first
    | scan("^<!-- code-review-severity: (.*) -->$")[0] | fromjson)?
  // error("no severity line")'
```

This prints a JSON object with a count per severity and its keys in alphabetical order, for example `{"nit": 1, "normal": 2, "pre_existing": 0}`. Except on a check run that [kept an earlier result](#when-a-push-keeps-the-earlier-result), the counts include findings from earlier reviews of the pull request whose threads are still open.

Under the title `Code review skipped — no new changes`, the counts leave out nits and pre-existing findings from earlier reviews that are still open. No Important finding from the earlier review is still open then.

**3. Act on the result**

Have your script handle these cases in order:

* **The title starts with `Code review not repeated`**: Code Review [kept an earlier result](#when-a-push-keeps-the-earlier-result) whose Important findings are still open, and the check run omits the severity line. Read the title before the counts, with `gh api repos/OWNER/REPO/check-runs/CHECK_RUN_ID --jq .output.title`. Fail the job if you want to gate the merge.
* **The title ends with `no new changes`**: let the job pass without reading the counts
* **`normal` is above zero**: fail the job if you want to gate the merge. The `normal` key holds the count of Important findings, so Claude found at least one bug worth fixing before merge. To print only that count, add `| .normal` before the closing single quote.
* **The line is missing**: the command prints an error that contains `no severity line` instead of counts, and exits with a non-zero status. Treat that as no verdict rather than as zero findings.

Under the title `Code review skipped: PR Steward's own push`, the counts are copied from the last review. They can include findings that PR Steward has since fixed, and they omit any problems in the [commits that Code Review skipped](/docs/en/pr-steward-setup#skip-code-review-on-pr-steward’s-pushes). To update the counts, comment `@claude review`. To require a review of those commits before the merge, fail the job on this title.

## Request a review

If your pull request is a draft or comes from a fork, automatic reviews skip it, so [request the review with a comment command](#review-drafts-and-pull-requests-from-forks). To get a review on your pull request, do one of these:

* **Open it or mark it ready**: in a repository set to **Once after PR creation** or **After every push**, a review starts when you open or reopen the pull request, or mark a draft ready for review.
* **Comment a command**: post [`@claude review`](#comment-commands) on the pull request.
* **Push a commit**: in a repository set to **After every push**, or on a pull request you subscribed with `@claude review always`, a review starts when you push. If your pull request still adds and removes the same lines after the push, Code Review can [keep the earlier result](#when-a-push-keeps-the-earlier-result) instead.
* **Click Re-run**: after a review fails or times out, [run the review again](/docs/en/code-review-troubleshooting#retrigger-a-failed-or-timed-out-review) from the check run. You can also click **Re-run** after a push that [kept the earlier result](#when-a-push-keeps-the-earlier-result). **Re-run** works only on pull requests from a branch in the same repository.
* **Wait for the automatic retry**: a review whose session was interrupted is retried once automatically. The [check run's summary](/docs/en/code-review-troubleshooting#retrigger-a-failed-or-timed-out-review) says when that's happening.

### Comment commands

Post one of these commands as a comment on the pull request:

| Command | What it does | When to use it |
| :- | :- | :- |
| `@claude review` | Starts a single review | You want one review now, such as on a pull request in a repository set to **Manual**, or another review right away in the other modes |
| `@claude review always` | Starts a review and subscribes the PR to push-triggered reviews going forward | You want subsequent pushes to start reviews, such as on a high-priority PR in a repository set to **Manual** |
| `@claude review once` | Same as `@claude review`: starts a single review without subscribing | The same cases as `@claude review` |
| `@claude review stop` | Ends the PR's subscription to push-triggered reviews, without starting a review or canceling one that's already running. Claude replies with a comment instead of a check run. | You subscribed a PR with `@claude review always` in a repository set to **Manual** or **Once after PR creation**, and no longer want each push to start a review |
| `@claude review off` or `@claude review pause` | Same as `@claude review stop` | The same cases as `@claude review stop` |

For any comment command to take effect, meet all of these conditions:

* Post it as a new top-level pull request comment, not an inline comment on a diff line and not the body of a review. Editing an earlier comment doesn't count.
* Put the whole command on one line at the start of the comment. Other text can follow it. If `always` or `stop` is misspelled or on a later line, Claude reads the comment as a plain `@claude review` and starts a single review. Capitalization doesn't matter.
* You need write, maintain, or admin permission on the repository. Claude checks this with GitHub for each person who comments, and comments from bots don't start reviews.
* The pull request must be open.

To confirm that Code Review accepted your review request, look for a **Claude Code Review** check run on the pull request with the title **Code review queued...**. The title changes to **Code review in progress...** when the review starts. If a review is already running on the pull request's latest commit, wait for that review to finish before you request another.

In a repository set to **After every push**, you keep getting reviews on pushes after you comment `@claude review stop`. To stop those reviews on one pull request, convert it to a [draft](#review-drafts-and-pull-requests-from-forks). When you mark it ready for review again, a review starts.

> [!NOTE]
>
> Before a July 2026 update, `@claude review` subscribed the PR to push-triggered reviews. If you relied on that behavior, comment `@claude review always` instead.

### What a later review covers

A later review that starts on its own, such as after a push, focuses on what changed since the last review and posts fewer [nits and pre-existing findings](#severity-levels). To see whether it left findings out as a result, look in the review body for a sentence that counts them:

* **Findings on code that hasn't changed since the last review**: the sentence ends "outside the scope of this re-review and not posted"
* **Nits and pre-existing findings**: the sentence ends "found and not posted"

To get a review that reports these kinds of findings, comment [`@claude review`](#comment-commands). It covers the whole pull request again.

### Review drafts and pull requests from forks

Automatic reviews skip both of these, so request the review with a comment command:

* **Draft pull requests**: a comment command runs on a draft, so you can request a review before you mark the pull request ready. If you comment `@claude review always` on a draft, the subscription takes effect once you mark the pull request ready.
* **Pull requests from forks**: the [conditions for comment commands](#comment-commands) still apply, and you need write access to the base repository

On a pull request from a fork, comment `@claude review` for each review, even after `@claude review always`.

### Use Code Review alongside the Claude Code GitHub Action

If the repository also runs the [Claude Code GitHub Action](/docs/en/github-actions) in interactive mode with its default `@claude` trigger phrase, you start the Action as well when you comment `@claude review`. To keep the two apart, set the Action's `trigger_phrase` input to a different phrase.

Also replace each `@claude` in your workflow's `if` condition with the new phrase, so that the Action starts on that phrase instead.

## Related resources

* [Troubleshoot Code Review](/docs/en/code-review-troubleshooting): a review that didn't start, failed, or was skipped for budget
* [Code Review](/docs/en/code-review): what the service is and how a review runs
* [Set up Code Review](/docs/en/code-review-setup): for Owners and Claude Ship admins, turn on Code Review and choose when reviews run and at what level
* [Customize Code Review](/docs/en/code-review-customize): change what Claude flags with `REVIEW.md` and `CLAUDE.md`
* [Code Review costs and usage](/docs/en/code-review-costs): how reviews are billed and where the spend limit is set
* [Review locally with `/code-review`](/docs/en/code-review-local): run a review of your branch from a Claude Code session