# Set up Code Review
Source: https://code.claude.com/docs/en/code-review-setup

Turn on Code Review for your Claude organization: connect GitHub, install the Claude GitHub App, choose repositories, and set when reviews run

An Owner or [Claude Ship admin](/docs/en/claude-ship#delegate-claude-ship-administration) of your Claude organization turns on Code Review in [**Organization settings > Claude Ship**](https://claude.ai/admin-settings/claude-ship#code-review) on claude.ai. Reviews run on Anthropic infrastructure, so you don't add workflow files to your repositories.

After setup, an Owner or Claude Ship admin chooses how thorough reviews are and when they run in each repository. You spend more at a higher review level and when reviews run more often. See [Code Review costs](/docs/en/code-review-costs#pricing).

## What you need to turn on Code Review

First check that your organization [qualifies for Code Review](/docs/en/code-review#availability). Then make sure you have this access, or someone who does:

| Access | Needed for |
| :- | :- |
| [Owner role](/docs/en/server-managed-settings#access-control) or the [Claude Ship Admin permission](/docs/en/claude-ship#delegate-claude-ship-administration) in your Claude organization | Turning on Code Review and changing its settings |
| Owner of the GitHub organization | Installing the Claude GitHub App and [linking it to your Claude organization](/docs/en/admin-setup#connected-github-accounts). If that's someone else, have them install and link the app before you start |
| Write access to each repository you add, from the GitHub account you connect to Claude | Adding the repository |

## Turn on Code Review

**1. Turn on the switch under Review**

Go to [**Organization settings > Claude Ship**](https://claude.ai/admin-settings/claude-ship#code-review) and turn on the switch under **Review**. In the **Turn on Code review** dialog, click **Turn on**.

If your organization already has the Claude GitHub App linked or repositories added, no other dialog follows and Code Review is on. Go to [Add more repositories](#add-more-repositories), then come back for the last step.

**2. Connect your GitHub account**

If a **Connect GitHub** dialog opens, click **Connect**. If your organization uses GitHub Enterprise Server, select your instance in the dialog first. GitHub asks you to authorize Claude, then returns you to the admin page with the **Add a repository** dialog open.

If **Add a repository** opened straight away, your account is already connected, so go on to the next step.

**3. Install the Claude GitHub App**

If the repositories you want are listed in the **Add a repository** dialog, or you find them by searching there, go on to the next step. Otherwise, install the Claude GitHub App, because the dialog lists only repositories the app can access:

* Click **Install GitHub App**. When no repositories are listed, it's a button in the dialog. Otherwise, it's at the bottom of the dialog's GitHub organization filter menu. GitHub's install page opens in a new tab.
* Pick the GitHub organization that owns the repositories.
* Choose which repositories the app can access.
* Approve the requested permissions. The set is broader than a review uses and is shared by other Claude features, such as [GitHub Actions](/docs/en/github-actions). See [what a review can access](/docs/en/code-review#what-a-review-can-access) and the [full permission list](/docs/en/github-actions#github-app-permissions).
* When the install completes, the tab returns to Claude. If it shows a **Finish connecting GitHub** button, click it to link the installation to your Claude organization.
* Go back to the admin page's tab, where the list in the dialog refreshes.

**4. Choose repositories**

Select the repositories you want reviewed, then click the button that adds them, which reads **Add 2 repositories** when you've selected two. You need write access to each repository from the GitHub account you connected. You can [add more repositories](#add-more-repositories) later.

**5. Click Turn on**

In the **Choose what Claude does on these repositories** dialog, leave the **Code review** checkbox selected. If the **Steward** checkbox is selected and you can change it, clear it unless you also want [PR Steward](/docs/en/pr-steward) on these repositories. Then click **Turn on**.

If you close the dialog any other way, your repositories stay added. To turn Code Review on then, use the switch under **Review** again.

Each repository starts set to review after every push, which runs the most reviews. To run fewer, [set when reviews run](#set-when-reviews-run).

**6. Verify with a test pull request**

Open a test pull request that's ready for review in one of the repositories you added. A check run named **Claude Code Review** appears within a few minutes. If you already set the repository to **Manual (@claude review)**, comment `@claude review` on the pull request to start the first review.

If no check run appears, see [No check run appears on the test pull request](/docs/en/code-review-troubleshooting#no-check-run-appears-on-the-test-pull-request).

Once the review arrives, send your developers [Read and request reviews on a pull request](/docs/en/code-review-pull-requests), which covers the severity levels, the comment commands, and how to respond to findings.

## Set defaults for your organization

An Owner or Claude Ship admin decides how thorough reviews are and how often they run. Set both in [**Organization settings > Claude Ship**](https://claude.ai/admin-settings/claude-ship#code-review): the default review level for your Claude organization, and when reviews run for each repository or for [a whole GitHub organization](#cover-a-whole-github-organization).

### Set the default review level

The review level sets how thorough each review is, and a more thorough review costs more. You set one default for the organization and can override it for individual repositories.

| Level | What it trades |
| :- | :- |
| Quick | A lighter pass. The fastest level, at the lowest cost |
| Standard | Balanced depth, speed, and cost. The default level |
| Deep | The most thorough pass. Takes the longest and costs the most |

* **Organization default**: select a level under **Review level** and confirm with **Change level**. Every repository uses it unless you give that repository its own.
* **One repository**: click **Edit** on the repository's row, then select a **Review level** there. To follow the organization's level, select the first option, **Default**. The level saves as soon as you select it.

A new level applies to reviews that start after the change. For what else drives the cost of each review, see [Code Review costs and usage](/docs/en/code-review-costs).

### Set when reviews run

Use each repository's **Review runs** setting to choose when its pull requests get reviewed.

* **Once after PR creation**: a review runs when a pull request is opened, reopened, or marked ready for review
* **After every push**: a review runs on pushes to the pull request branch, catching new issues as the pull request evolves and auto-resolving threads when you fix flagged issues
* **Manual (@claude review)**: a review runs on request. Comment [`@claude review`](/docs/en/code-review-pull-requests#comment-commands) to request one, or `@claude review always` to also subscribe the pull request to reviews on subsequent pushes.

Manual is useful for high-traffic repositories where you want to opt specific pull requests into review, or to start reviewing pull requests only once they're ready. To compare what each option does to spend, see [How often reviews run](/docs/en/code-review-costs#how-often-reviews-run).

To change the setting on the [**Claude Ship**](https://claude.ai/admin-settings/claude-ship#code-review) page, click **Edit** on the repository's row in the **Repositories** table and select a **Review runs** option:

![A repository's Edit dialog with the Review runs menu open, listing Once after PR creation, After every push, which is selected, and Manual (@claude review).](https://mintcdn.com/claude-code/UCPg5ZI_NTwXUI09/images/code-review-setup-review-runs-light.png?fit=max\&auto=format\&n=UCPg5ZI_NTwXUI09\&q=85\&s=3c9f992b3342f07279d9d4c7c10cb027)

Your choice saves as soon as you select it. The **Repositories** table's **Code review** column shows it shortened to Once per PR, Every push, or Manual.

* **Drafts and pull requests from forks**: whichever option you choose, [automatic reviews skip both](/docs/en/code-review-pull-requests#review-drafts-and-pull-requests-from-forks)
* **New repositories**: a repository you add from the **Add a repository** dialog starts at **After every push**. If its GitHub organization is [covered as a whole](#cover-a-whole-github-organization), it takes that organization row's setting instead.
* **A [Claude Approvals](/docs/en/approvals) policy file**: in a repository that has one, [reviews can start](/docs/en/approvals-setup#what-approvals-costs) that this setting wouldn't start, and [automatic ones can stop](/docs/en/approvals-policy#advisory)

### Turn tip comments on or off

A tip comment is a short comment Claude posts on a pull request when no review starts, saying why and what to do next. **Show tips on pull requests** is on by default. With it on, Claude posts a tip in each of these cases, explaining:

* **The repository is set to Manual**: how to request a review with a comment
* **The pull request comes from a fork**: that a maintainer can request the review
* **A bot comments `@claude review`, or someone without write access comments it on someone else's pull request**: who can request a review
* **The GitHub organization isn't linked to your Claude organization**: that reviews are paused, and how to link it

Turn the setting off to stop these comments.

### What developers can change

Developers ask an Owner or [Claude Ship admin](/docs/en/claude-ship#delegate-claude-ship-administration) to change the review level, the **Review runs** setting, or which repositories get reviews. From GitHub, developers can take these actions themselves:

* **Request a review**: comment [`@claude review`](/docs/en/code-review-pull-requests#comment-commands) on a pull request. This needs write access to the repository, and it works on [drafts and pull requests from forks](/docs/en/code-review-pull-requests#review-drafts-and-pull-requests-from-forks), which automatic reviews skip.
* **Subscribe one pull request to a review on each push**: comment `@claude review always` on a pull request that isn't [a draft or from a fork](/docs/en/code-review-pull-requests#review-drafts-and-pull-requests-from-forks), such as in a repository set to Manual
* **Change what reviews flag**: commit [`REVIEW.md` and `CLAUDE.md` files](/docs/en/code-review-customize) to the repository, for example to add a check

Reviews that developers request are [billed to your organization](/docs/en/code-review-costs#pricing). To limit what Code Review spends in a month, see [Limit your spend](/docs/en/code-review-costs#limit-your-spend).

## Manage repositories

You can [add repositories](#add-more-repositories), [cover a whole GitHub organization](#cover-a-whole-github-organization), or [turn off Code Review or remove a repository](#turn-off-code-review-or-remove-a-repository).

### Add more repositories

To add repositories after setup, click **Add** above the **Repositories** table in [**Organization settings > Claude Ship**](https://claude.ai/admin-settings/claude-ship#code-review). The **Add a repository** dialog opens.

Select repositories and click the button that adds them, which reads **Add 2 repositories** when you've selected two.

* **A Connect GitHub dialog opens first**: follow the step [Connect your GitHub account](#turn-on-code-review), which ends with **Add a repository** open
* **A repository isn't listed**: see [A repository isn't listed in Add a repository](/docs/en/code-review-troubleshooting#a-repository-isn’t-listed-in-add-a-repository).
* **You want every repository in a GitHub organization**: [cover the organization](#cover-a-whole-github-organization)
* **These are your organization's first repositories**: the **Choose what Claude does on these repositories** dialog follows. Set its checkboxes as in the step [Click Turn on](#turn-on-code-review), then click its button, which reads **Turn on** or **Done**. Either way, Code Review is on afterward.

### Cover a whole GitHub organization

To turn on Code Review for every repository in a GitHub organization, set **Review runs** on the organization's row in the **Repositories** table. Code Review then covers the repositories there that the Claude GitHub App can access, including repositories added later. This can raise spend significantly. You need all of these:

* The GitHub account you connected to Claude is an owner of that GitHub organization.
* The organization is on github.com. Personal GitHub accounts aren't eligible.
* A [monthly spend limit](/docs/en/code-review-costs#limit-your-spend) is set, for your Claude organization or for Code Review.

To cover the organization, click **Edit** on its row, select a **Review runs** option, and confirm. The options are the three from [Set when reviews run](#set-when-reviews-run) plus **Off**.

After you confirm, these changes take effect:

* **Selected repositories**: if the Claude GitHub App was installed on selected repositories rather than all of them, Claude reviews those repositories; change the app's repository access on GitHub to cover the rest.
* **Existing settings**: each time you set the row, every repository in that GitHub organization takes the option you select, including repositories you had set individually. Repositories you turned off on their own rows stay off.
* **Individual changes afterward**: a repository you later set differently from its organization is marked **Custom** in the table.

### Turn off Code Review or remove a repository

In [**Organization settings > Claude Ship**](https://claude.ai/admin-settings/claude-ship#code-review), you can turn off Code Review for one repository, a GitHub organization, or everything, or remove a repository:

* **One repository, keeping it in the list**: click **Edit** on its row and turn off **Code review**. The table shows the repository as Off.
* **One repository, removing it**: click **Edit** on its row, then **Remove repository** at the bottom of the dialog. Another Claude organization can then set that repository up. While the repository's GitHub organization is covered as a whole, you can't remove it; turn off its **Code review** switch instead.
* **A whole GitHub organization**: click **Edit** on the organization's row and select **Off**. This also turns off repositories in that organization that you added one at a time.
* **Everything**: turn off the switch under **Review**. Your repository list stays so you can turn the switch back on later.

With a repository's **Code review** switch off, or with the switch under **Review** off, a [Claude Approvals](/docs/en/approvals-setup#what-approvals-costs) policy can start billed reviews. To stop those, change the policy or [turn off Approvals](/docs/en/approvals-setup#turn-off-approvals). Code Review's spend limit applies to them.

## Related resources

* [Code Review costs and usage](/docs/en/code-review-costs): how the review level and when reviews run affect spend, how to set a spend limit, and where to see usage
* [Read and request reviews on a pull request](/docs/en/code-review-pull-requests): what developers see on a pull request and the comment commands
* [Customize Code Review](/docs/en/code-review-customize): tune what Claude flags with `REVIEW.md` and `CLAUDE.md`
* [GitHub Enterprise Server](/docs/en/github-enterprise-server): connect a self-hosted GitHub instance before setup