# Troubleshoot Code Review
Source: https://code.claude.com/docs/en/code-review-troubleshooting

Fix a Code Review that didn't start, failed, or was skipped for budget, find missing findings, and resolve setup and `REVIEW.md` problems.

To troubleshoot [Code Review](/docs/en/code-review) on a pull request, start with the **Claude Code Review** check run. Its title says how far the review got.

## Check how far the review got

The following table shows what common titles of the **Claude Code Review** check run on your pull request mean, and what to do:

| Check run title | What it means | What to do |
| :- | :- | :- |
| **Code review queued...** or **Code review in progress...** | The review is waiting to start or running | Wait for the title to change |
| **Code review found no issues** | The review finished and posted no findings | If the pull request had an earlier review, look in the review body for a count of [findings the review omitted](/docs/en/code-review-pull-requests#what-a-later-review-covers) |
| A title that says issues were found | The review finished with findings | If you don't see them on the diff, see [Find issues that aren't showing as inline comments](#find-issues-that-aren’t-showing-as-inline-comments) |
| **Code review skipped — no new changes** | Code Review kept the result of an earlier review after your latest push | To get a review anyway, comment `@claude review` |
| **Code review skipped: PR Steward's own push** | The push wasn't reviewed, because your organization chose to [skip Code Review on PR Steward's pushes](/docs/en/pr-steward-setup#skip-code-review-on-pr-steward’s-pushes) | To get a review anyway, comment `@claude review` |
| **Code review not repeated — earlier findings still open** | Code Review kept the result of an earlier review after your latest push, and Important findings from that review are still open | Push a fix, or to get a review anyway, comment `@claude review`. See [When a push keeps the earlier result](/docs/en/code-review-pull-requests#when-a-push-keeps-the-earlier-result) |
| **Code review failed** or **Code review timed out** | The review didn't finish | To run it again, see [Retrigger a failed or timed-out review](#retrigger-a-failed-or-timed-out-review) |
| **Code review not run: no policy rule uses it** | An automatic review didn't run, because of the repository's Claude Approvals policy | See [Code review not run: no policy rule uses it](#code-review-not-run-no-policy-rule-uses-it) |
| **Code review declined** | The review didn't run | Read the check run's summary. If it names a budget or a spend limit, see [Review didn't run and the PR shows a budget message](#review-didn’t-run-and-the-pr-shows-a-budget-message) |
| No check run | No review started | Comment `@claude review`. If no check run appears after that, see [A comment command didn't start a review](#a-comment-command-didn’t-start-a-review) |

## A review didn't start

Use these cases when no **Claude Code Review** check run appears, or when Claude posts a comment saying the review was skipped. One case covers a check run whose title says that no review ran.

### A comment command didn't start a review

After you comment `@claude review`, look for a **Claude Code Review** check run titled **Code review queued...** or **Code review in progress...** on the pull request. An 👀 reaction on your comment doesn't confirm a review is coming. If no check run appears, look for each of these causes:

* **Code Review isn't on for this repository**: ask an Owner or [Claude Ship admin](/docs/en/claude-ship#delegate-claude-ship-administration) to [add the repository](/docs/en/code-review-setup#add-more-repositories). If a [Claude Approvals](/docs/en/approvals) policy reads Claude's review, a new comment with only `@claude review` can still start one.
* **The comment doesn't meet a condition**: if you put the command in an inline comment, a review body, or an edit, post it again at the start of a new top-level comment. For the other requirements, see the [conditions for comment commands](/docs/en/code-review-pull-requests#comment-commands).
* **You don't have write access**: you need write, maintain, or admin permission on the repository. On a pull request from a fork, the permission that counts is on the base repository. Unless the pull request is yours, Claude can reply with a [tip](/docs/en/code-review-setup#turn-tip-comments-on-or-off): "No review was started: manual reviews can only be requested by someone with write access to this repository." Ask someone with write access to comment instead.
* **The budget ran out**: Claude posts a comment that begins with "⚠️ Code review skipped". See [Review didn't run and the PR shows a budget message](#review-didn’t-run-and-the-pr-shows-a-budget-message).

### Code review not run: no policy rule uses it

This title on the **Claude Code Review** check means that the repository has a [Claude Approvals](/docs/en/approvals) policy file, and the policy asks for no review on this pull request. To get a review anyway, comment `@claude review` on the pull request. To bring automatic reviews back, [name Code Review in a rule that has a `verdict` and matches the changed files](/docs/en/approvals-policy#advisory).

### Review didn't run and the PR shows a budget message

When your organization's budget can't cover a review, Code Review skips the review and Claude posts a comment on the pull request that begins with "⚠️ Code review skipped". In some of these cases a check run titled **Code review declined** also appears.

The comment's wording tells you why the review was skipped:

* **"has reached its monthly code review spending cap"**: the [monthly spend limit for Code Review](/docs/en/code-review-costs#limit-your-spend) was reached. Reviews resume at the start of the next billing period. To get them sooner, ask an Owner to raise the limit.
* **"monthly spend limit for this repository is used up"**: the [repository's monthly spend limit](/docs/en/code-review-costs#set-a-monthly-spend-limit-for-a-repository) has too little left for another review. Ask an Owner to raise it, or wait for spend to reset on the first of the month (UTC).
* **"has no extra usage available to pay for this review"**: your organization's [usage credits](https://support.claude.com/en/articles/12429409-extra-usage-for-paid-claude-plans) balance is empty, or its overall monthly spend limit was reached. Ask an Owner to [add usage credits or raise that limit](/docs/en/code-review-costs#limit-your-spend).
* **"is too low to start another review"**: what's left of the budget or balance is less than the expected cost of one review. Ask an Owner to [raise the limit or add usage credits](/docs/en/code-review-costs#limit-your-spend).

After the budget is restored, comment `@claude review` on the pull request to get the review that was skipped. The [conditions for comment commands](/docs/en/code-review-pull-requests#comment-commands) apply, so the commenter needs write access.

## Retrigger a failed or timed-out review

If the check run's summary says "The review session was interrupted before it could finish. A new review of this commit has been queued automatically.", wait for the new review.

Otherwise, when the check run's title is **Code review failed** or **Code review timed out**, run the review again with a comment or a re-run:

* **Comment `@claude review`**: post it as a top-level comment on the pull request.
* **Click Re-run**: if the pull request isn't [from a fork](/docs/en/code-review-pull-requests#review-drafts-and-pull-requests-from-forks), click **Re-run** on the **Claude Code Review** check in GitHub's **Checks** tab.

## Find issues that aren't showing as inline comments

If the check run title says issues were found but you don't see inline review comments on the diff, look in these other locations where findings are surfaced:

* **Check run table**: open the **Checks** tab and select **Claude Code Review**. The severity table lists findings with their file, line, and summary, including findings whose inline comment GitHub rejected.
* **Files changed annotations**: open the **Files changed** tab on the PR. A finding that has a line but wasn't posted as an inline comment appears there as an annotation on the lines concerned.
* **Whole-file comments**: open the **Conversation** tab on the PR and look for a comment from Claude on a whole file
* **Review body**: in the **Conversation** tab, look for an **Additional findings** heading in Claude's review

## The check run mentions REVIEW.md

These are four of the messages a check run can carry about `REVIEW.md`:

* **"This review applied the repository's review instructions (REVIEW.md) from its default branch, which is not protected against direct pushes."**: the review read the root file only. See [Which branch REVIEW.md is read from](/docs/en/code-review-customize#which-branch-review-md-is-read-from) for what protecting the branch changes.
* **"were not applied to this review: branch protection could not be confirmed"**: the review skipped every `REVIEW.md`.
* **"they link to a file this pull request modifies, or carry more links than the review checks"**: the review skipped the root `REVIEW.md`, or the number of subdirectory `REVIEW.md` files the message gives. Check the skipped file for each cause. For the root `REVIEW.md`, check the [files it includes](/docs/en/code-review-customize#include-other-files-in-review-md) too:
  * **Too many links**: it carries more than 64 Markdown links. Cut links to [64 or fewer](/docs/en/code-review-customize#include-other-files-in-review-md).
  * **A link the review can't parse**: it has a malformed Markdown link. Fix or remove the link.
  * **A link to a changed file**: it links to a file or folder this pull request changes, and the review couldn't leave out only the lines with that link. Write the rule in `REVIEW.md` itself.
* **"include line(s) in the root REVIEW.md were skipped on this review"**: your root `REVIEW.md` applied, but the files those lines name didn't. Check the lists under [Include other files in REVIEW.md](/docs/en/code-review-customize#include-other-files-in-review-md) and, for a skill, under [Include a skill file](/docs/en/code-review-customize#include-a-skill-file).

## Setup problems

These cases come up for an Owner or Claude Ship admin while [setting up Code Review](/docs/en/code-review-setup).

### A repository isn't listed in Add a repository

Search for the repository by name first, because the dialog loads only part of a long list. The dialog lists a repository only if the Claude GitHub App can access it. Click **Install GitHub App** and give the app access to the repository. When no repositories are listed, **Install GitHub App** is a button in the dialog. Otherwise, it's at the bottom of the dialog's GitHub organization filter menu.

### No check run appears on the test pull request

In [**Organization settings > Claude Ship**](https://claude.ai/admin-settings/claude-ship#code-review), confirm that the switch under **Review** is on and that the repository is listed under **Repositories**. Also confirm that the Claude GitHub App has access to it. In a repository with automatic reviews, mark a draft pull request ready for review. In a repository set to **Manual (@claude review)**, comment `@claude review` to start the first review.

## Related resources

* [Read and request reviews on a pull request](/docs/en/code-review-pull-requests): what the findings and the check run mean, and the comment commands
* [Set up Code Review](/docs/en/code-review-setup): for Owners and Claude Ship admins, turn on Code Review and manage repositories
* [Code Review costs and usage](/docs/en/code-review-costs): the spend limits behind a budget message
* [Customize Code Review](/docs/en/code-review-customize): which copy of `REVIEW.md` a review reads