# Common workflows
Source: https://code.claude.com/docs/en/common-workflows

Step-by-step guides for exploring codebases, fixing bugs, refactoring, testing, and other everyday tasks with Claude Code.

This page collects short recipes for everyday development. For higher-level guidance on prompting and context management, see [Best practices](/docs/en/best-practices).

This page covers:

* [Prompt recipes](#prompt-recipes) for exploring code, fixing bugs, refactoring, testing, PRs, and documentation
* [Resume previous conversations](#resume-previous-conversations) so a task can span multiple sittings
* [Run parallel sessions with worktrees](#run-parallel-sessions-with-worktrees) so concurrent edits don't collide
* [Plan before editing](#plan-before-editing) to review the approach before Claude starts the work
* [Delegate research to subagents](#delegate-research-to-subagents) to keep your main context clean
* [Pipe Claude into scripts](#pipe-claude-into-scripts) for CI and batch processing

## Prompt recipes

These are prompt patterns for everyday tasks like exploring unfamiliar code, debugging, refactoring, writing tests, and creating PRs. Each works in any Claude Code surface; adapt the wording to your project.

### Understand new codebases

For configuring Claude Code in a monorepo or large codebase, see [Monorepos and large repos](/docs/en/large-codebases).

#### Get a quick codebase overview

Suppose you've just joined a new project and need to understand its structure quickly.

**1. Navigate to the project root directory**

```bash theme={null}
cd /path/to/project 
```

Replace `/path/to/project` with the path to your project.

**2. Start Claude Code**

```bash theme={null}
claude 
```

**3. Ask for a high-level overview**

```text wrap theme={null}
give me an overview of this codebase
```

**4. Dive deeper into specific components**

```text wrap theme={null}
explain the main architecture patterns used here
```

```text wrap theme={null}
what are the key data models?
```

```text wrap theme={null}
how is authentication handled?
```

> [!TIP]
>
> Tips:
>
> * Start with broad questions, then narrow down to specific areas
> * Ask about coding conventions and patterns used in the project
> * Request a glossary of project-specific terms

#### Find relevant code

Suppose you need to locate code related to a specific feature or functionality.

**1. Ask Claude to find relevant files**

```text wrap theme={null}
find the files that handle user authentication
```

**2. Get context on how components interact**

```text wrap theme={null}
how do these authentication files work together?
```

**3. Understand the execution flow**

```text wrap theme={null}
trace the login process from front-end to database
```

> [!TIP]
>
> Tips:
>
> * Be specific about what you're looking for
> * Use domain language from the project
> * Install a [code intelligence plugin](/docs/en/plugins/code-intelligence) for your language to give Claude precise "go to definition" and "find references" navigation

***

### Fix bugs efficiently

Suppose you've encountered an error message and need to find and fix its source.

**1. Share the error with Claude**

```text wrap theme={null}
I'm seeing an error when I run npm test
```

**2. Ask for fix recommendations**

```text wrap theme={null}
suggest a few ways to fix the @ts-ignore in user.ts
```

**3. Apply the fix**

```text wrap theme={null}
update user.ts to add the null check you suggested
```

> [!TIP]
>
> Tips:
>
> * Tell Claude the command to reproduce the issue and get a stack trace
> * Mention any steps to reproduce the error
> * Let Claude know if the error is intermittent or consistent

***

### Refactor code

Suppose you need to update old code to use modern patterns and practices.

For porting an entire codebase to a new language, see [how Anthropic runs large-scale code migrations with Claude Code](https://claude.com/blog/ai-code-migration) on the blog.

**1. Identify legacy code for refactoring**

```text wrap theme={null}
find deprecated API usage in our codebase
```

**2. Get refactoring recommendations**

```text wrap theme={null}
suggest how to refactor utils.js to use modern JavaScript features
```

**3. Apply the changes safely**

```text wrap theme={null}
refactor utils.js to use ES2024 features while maintaining the same behavior
```

**4. Verify the refactoring**

```text wrap theme={null}
run tests for the refactored code
```

> [!TIP]
>
> Tips:
>
> * Ask Claude to explain the benefits of the modern approach
> * Request that changes maintain backward compatibility when needed
> * Do refactoring in small, testable increments

***

### Work with tests

Suppose you need to add tests for uncovered code.

**1. Identify untested code**

```text wrap theme={null}
find functions in NotificationsService.swift that are not covered by tests
```

**2. Generate test scaffolding**

```text wrap theme={null}
add tests for the notification service
```

**3. Add meaningful test cases**

```text wrap theme={null}
add test cases for edge conditions in the notification service
```

**4. Run and verify tests**

```text wrap theme={null}
run the new tests and fix any failures
```

Claude can generate tests that follow your project's existing patterns and conventions. When asking for tests, be specific about what behavior you want to verify. Claude examines your existing test files to match the style, frameworks, and assertion patterns already in use.

To improve coverage, ask Claude to identify edge cases you might have missed. Claude can analyze your code paths and suggest tests for error conditions, boundary values, and unexpected inputs that are often overlooked.

***

### Create pull requests

You can create pull requests by asking Claude directly ("create a pr for my changes"), or guide Claude through it step-by-step:

**1. Summarize your changes**

```text wrap theme={null}
summarize the changes I've made to the authentication module
```

**2. Generate a pull request**

```text wrap theme={null}
create a pr
```

**3. Review and refine**

```text wrap theme={null}
enhance the PR description with more context about the security improvements
```

To find the session later, run `claude --from-pr 1234` with your own PR number, which opens the session picker filtered to sessions linked to that PR, or paste the PR URL into the [`/resume` picker](/docs/en/sessions#use-the-session-picker) search. Claude Code links the session to the PR when Claude creates it with `gh pr create` or `glab mr create`, and when Claude [works on an existing PR](/docs/en/agent-view#pull-request-status).

> [!TIP]
>
> Review Claude's generated PR before submitting and ask Claude to highlight potential risks or considerations.

### Handle documentation

Suppose you need to add or update documentation for your code.

**1. Identify undocumented code**

```text wrap theme={null}
find functions without proper JSDoc comments in the auth module
```

**2. Generate documentation**

```text wrap theme={null}
add JSDoc comments to the undocumented functions in auth.js
```

**3. Review and enhance**

```text wrap theme={null}
improve the generated documentation with more context and examples
```

**4. Verify documentation**

```text wrap theme={null}
check if the documentation follows our project standards
```

> [!TIP]
>
> Tips:
>
> * Specify the documentation style you want (JSDoc, docstrings, etc.)
> * Ask for examples in the documentation
> * Request documentation for public APIs, interfaces, and complex logic

***

### Work in notes and non-code folders

Claude Code works in any directory. Run it inside a notes vault, a documentation folder, or any collection of markdown files to search, edit, and reorganize content the same way you would code. Claude reads files fresh on each tool call, so it sees edits you make in another application the next time it reads that file.

***

### Work with images

Suppose you need to work with images in your codebase, and you want Claude's help analyzing image content.

**1. Add an image to the conversation**

You can use any of these methods:

1. Drag and drop an image into the Claude Code window
2. Copy an image and paste it into the CLI with `Ctrl+V`, or with [`Alt+V` on Windows and WSL](/docs/en/interactive-mode#general-controls)
3. Provide an image path to Claude, for example "Analyze this image: /path/to/your/image.png"

**2. Ask Claude to analyze the image**

```text wrap theme={null}
What does this image show?
```

```text wrap theme={null}
Describe the UI elements in this screenshot
```

```text wrap theme={null}
Are there any problematic elements in this diagram?
```

**3. Use images for context**

```text wrap theme={null}
Here's a screenshot of the error. What's causing it?
```

```text wrap theme={null}
This is our current database schema. How should we modify it for the new feature?
```

**4. Get code suggestions from visual content**

```text wrap theme={null}
Generate CSS to match this design mockup
```

```text wrap theme={null}
What HTML structure would recreate this component?
```

> [!TIP]
>
> Tips:
>
> * Use images when text descriptions would be unclear or cumbersome
> * Include screenshots of errors, UI designs, or diagrams for better context
> * You can work with multiple images in a conversation
> * Image analysis works with diagrams, screenshots, mockups, and more
> * When Claude references images (for example, `[Image #1]`), `Cmd+Click` (Mac) or `Ctrl+Click` (Windows/Linux) the link to open the image in your default viewer

***

### Reference files and directories

Use @ to quickly include files or directories without waiting for Claude to read them.

**1. Reference a single file**

```text wrap theme={null}
Explain the logic in @src/utils/auth.js
```

This includes the content of the file in the conversation when it fits the [Read tool](/docs/en/tools-reference#read-tool-behavior)'s token limit, 25,000 tokens by default. A text file larger than 256KB isn't included.

**2. Reference a directory**

```text wrap theme={null}
What's the structure of @src/components?
```

**3. Reference MCP resources**

```text wrap theme={null}
Show me the data from @github:repos/owner/repo/issues
```

See [MCP resources](/docs/en/mcp#use-mcp-resources) for details.

> [!TIP]
>
> Tips:
>
> * File paths can be relative or absolute
> * Type `@` to open a suggestion menu and press Tab to complete the path
> * @ file references add `CLAUDE.md` in the file's directory and parent directories to context
> * Directory references show file listings, not contents
> * You can reference multiple files in a single message (for example, "@file1.js and @file2.js")

To stop `@` references from including file contents and directory listings, set [`CLAUDE_CODE_DISABLE_FILE_MENTIONS`](/docs/en/env-vars#variables) to `1` in your shell or in the [`env` block](/docs/en/env-vars#set-variables-in-settings-files) of user settings or [managed settings](/docs/en/managed-settings). Claude then receives the paths you referenced with a note to read them using its file tools. The variable requires Claude Code v2.1.299 or later, and Claude Code ignores it in project and local settings.

Your [`PreToolUse` hooks](/docs/en/hooks#pretooluse) don't run when Claude Code includes a file you reference with `@`, because it makes no tool call. If you rely on those hooks to control what Claude reads, block specific paths or stop `@` references from including files:

* **Block specific paths**: add a [`Read` deny rule](/docs/en/permissions#read-and-edit) for them. Claude Code doesn't include a file that the rule matches.
* **Stop `@` references from including files**: set `CLAUDE_CODE_DISABLE_FILE_MENTIONS=1`, which stops `@` file and directory references in your messages from including content, even for paths your hooks don't check. Your matching hooks then run before Claude opens a referenced path with a tool such as `Read`.

***

### Run Claude on a schedule

Suppose you want Claude to handle a task automatically on a recurring basis, like reviewing open PRs every morning, auditing dependencies weekly, or checking for CI failures overnight.

Pick a scheduling option based on where you want the task to run:

| Option | Where it runs | Best for |
| :- | :- | :- |
| [Cloud scheduled tasks](/docs/en/routines) | Cloud, Anthropic-managed by default | Tasks that should run even when your computer is off. Can also trigger on API calls or GitHub events in addition to a schedule. Configure at [claude.ai/code/routines](https://claude.ai/code/routines). |
| [Desktop scheduled tasks](/docs/en/desktop-scheduled-tasks) | Your machine, via the desktop app | Tasks that need direct access to local files, tools, or uncommitted changes. |
| [GitHub Actions](/docs/en/github-actions) | Your CI pipeline | Tasks tied to repo events like opened PRs, or cron schedules that should live alongside your workflow config. |
| [`/loop`](/docs/en/scheduled-tasks) | The current CLI session | Quick polling while a session is open. |

> [!TIP]
>
> When writing prompts for scheduled tasks, be explicit about what success looks like and what to do with results. The task runs autonomously, so it can't ask clarifying questions. For example: "Review open PRs labeled `needs-review`, leave inline comments on any issues, and post a summary in the `#eng-reviews` Slack channel."

***

### Ask Claude about its capabilities

Claude can answer questions about its own features and limitations. To get an answer from the current documentation, ask it to check the Claude Code docs.

#### Example questions

```text wrap theme={null}
check the Claude Code docs: can Claude Code create pull requests?
```

```text wrap theme={null}
how does Claude Code handle permissions?
```

```text wrap theme={null}
what skills are available?
```

```text wrap theme={null}
how do I use MCP with Claude Code?
```

```text wrap theme={null}
how do I configure Claude Code for Amazon Bedrock?
```

```text wrap theme={null}
what are the limitations of Claude Code?
```

> [!NOTE]
>
> Run `/powerup` in the terminal for interactive lessons with animated demos.

> [!TIP]
>
> Tips:
>
> * Ask specific questions to get detailed answers
> * Claude can explain complex features like MCP integration, enterprise configurations, and advanced workflows

***

## Resume previous conversations

When a task spans multiple sittings, pick up where you left off instead of re-explaining context. Claude Code saves every conversation locally.

```bash theme={null}
claude --continue
```

This resumes the most recent session in the current directory; if there isn't one yet, it prints `No conversation found to continue` and exits. Use `claude --resume` to choose from a list, or `/resume` from inside a running session. See [Manage sessions](/docs/en/sessions) for naming, branching, and the full picker reference.

## Run parallel sessions with worktrees

Work on a feature in one terminal while Claude fixes a bug in another, without the edits colliding. Each [git worktree](https://git-scm.com/docs/git-worktree) is a separate checkout on its own branch, created from an existing commit, so the repository needs at least one commit first.

```bash theme={null}
claude --worktree feature-auth
```

Run the same command with a different name in a second terminal to start an isolated parallel session. See [Worktrees](/docs/en/worktrees) for cleanup, `.worktreeinclude`, and non-git VCS support. To monitor parallel sessions from one screen instead of separate terminals, see [background agents](/docs/en/agent-view).

## Plan before editing

For changes you want to review first, switch to plan mode. Claude reads files and proposes a plan before starting the work. The status bar shows `⏸ plan mode on` while plan mode is active.

```bash theme={null}
claude --permission-mode plan
```

See [Plan mode](/docs/en/permission-modes#analyze-before-you-edit-with-plan-mode) for the approval flow and editing the plan in your text editor.

## Delegate research to subagents

Exploring a large codebase fills your context with file reads. Delegate the exploration so only the findings come back.

```text wrap theme={null}
use a subagent to investigate how our auth system handles token refresh
```

The subagent reads files in its own context window and reports a summary. See [Subagents](/docs/en/sub-agents) for defining custom agents with their own tools and prompts.

## Pipe Claude into scripts

Run Claude non-interactively for CI, pre-commit hooks, or batch processing.

```bash theme={null}
git log --oneline -20 | claude -p "summarize these recent commits"
```

See [Non-interactive mode](/docs/en/headless) for output formats, permission flags, and fan-out patterns.

## Next steps

> [card] [Best practices](/docs/en/best-practices)
>
> Patterns for getting the most out of Claude Code

> [card] [Manage sessions](/docs/en/sessions)
>
> Resume, name, and branch conversations

> [card] [Worktrees](/docs/en/worktrees)
>
> Run isolated parallel sessions

> [card] [Extend Claude Code](/docs/en/features-overview)
>
> Add skills, hooks, MCP, subagents, and plugins