# Let Claude use your computer from the CLI
Source: https://code.claude.com/docs/en/computer-use

Enable computer use in the Claude Code CLI so Claude can open apps, click, type, and see your screen on macOS.

> [!NOTE]
>
> In the CLI, computer use requires macOS 14 or later and an interactive session. Computer use is available for Pro, Max, and Ultra plans, and in public beta for Team and Enterprise plans. On Team and Enterprise, you need Claude Code v2.1.336 or later, and an Owner must turn on computer use for your organization.

Computer use lets Claude open apps, control your screen, and work on your machine the way you would. From the CLI, Claude can compile a Swift app, launch it, click through every button, and screenshot the result, all in the same conversation where it wrote the code.

This page covers how computer use works in the CLI. For the Desktop app on macOS or Windows, see [computer use in Desktop](/docs/en/desktop#let-claude-use-your-computer).

## What you can do with computer use

Computer use handles tasks that require a GUI: anything you'd normally have to leave the terminal and do by hand.

* **Build and validate native apps**: ask Claude to build a macOS menu bar app. Claude writes the Swift, compiles it, launches it, and clicks through every control to verify it works before you ever open it.
* **End-to-end UI testing**: point Claude at a local Electron app and say "test the onboarding flow." Claude opens the app, clicks through signup, and screenshots each step. No Playwright config, no test harness.
* **Debug visual and layout issues**: tell Claude "the modal is clipping on small windows." Claude resizes the window, reproduces the bug, screenshots it, patches the CSS, and verifies the fix. Claude sees what you see.
* **Drive GUI-only tools**: interact with design tools, hardware control panels, the iOS Simulator, or proprietary apps that have no CLI or API.

## When computer use applies

Claude has several ways to interact with an app or service. Computer use is the broadest and slowest, so Claude tries the most precise tool first:

* If you have an [MCP server](/docs/en/mcp) for the service, Claude uses that.
* If the task is a shell command, Claude uses Bash.
* If the task is browser work and you have [Claude in Chrome](/docs/en/chrome) set up, Claude uses that.
* If none of those apply, Claude uses computer use.

Screen control is reserved for things nothing else can reach: native apps, simulators such as the iOS Simulator, and tools without an API.

## Enable computer use

Computer use is available as a built-in MCP server called `computer-use`. It's off by default until you enable it.

If Claude Code asks **Turn on computer use?** during a task, choose one of these answers:

* **Turn on**: allows computer use in all your projects except any where you've disabled it in `/mcp`. Then follow the **Grant macOS permissions** step below.
* **Not now**: Claude Code can ask again later
* **Turn off**: Claude Code doesn't ask again in any project until you enable computer use in `/mcp`

To turn it on yourself, follow these steps in any project where `/mcp` shows `computer-use` as disabled:

**1. Open the MCP menu**

In an interactive Claude Code session, run:

```text theme={null}
/mcp
```

**2. Enable the server**

Select `computer-use` in the server list and choose **Enable**. If Claude Code asks **Turn on computer use?**, choose **Turn on**.

**3. Grant macOS permissions**

The first time Claude tries to use your computer, you'll see a prompt to grant two macOS permissions:

* **Accessibility**: lets Claude click, type, and scroll. On macOS 27.0 to 27.2, look for **Device Control and Data Access** in System Settings instead.
* **Screen Recording**: lets Claude see what's on your screen

To grant Accessibility on macOS 27.3 or later, open **System Settings > Privacy & Security > System & App Protection Override**, click **+**, and add your terminal app. Then click **Override System Protections**, which lets your terminal app control your whole Mac.

Claude can't click or type reliably if you click **Choose Apps**. If you already clicked **Choose Apps**, remove your terminal app from **System & App Protection Override** and add it again with **+**.

The prompt includes links to open the relevant System Settings pane. Grant both permissions, then select **Try again** in the prompt. macOS may require you to restart Claude Code after granting Screen Recording.

After setup, ask Claude to do something that needs the GUI:

```text theme={null}
Build the app target, launch it, and click through each tab to make
sure nothing crashes. Screenshot any error states you find.
```

## Approve apps per session

Enabling the `computer-use` server doesn't grant Claude access to every app on your machine. The first time Claude needs a specific app in a session, a prompt appears in your terminal showing:

* Which apps Claude wants to control
* Any extra permissions requested, such as clipboard access
* How many other apps will be hidden, if Claude will take [full control](#background-and-full-control) of your screen

Choose **Allow for this session** or **Deny**.

Apps with broad reach show an extra warning in the prompt so you know what approving them grants:

| Warning | Applies to |
| :- | :- |
| Can run commands on your computer | Terminal, iTerm, VS Code, Warp, and other terminals and IDEs |
| Can open, change, or delete any file, and run apps and scripts | Finder |
| Can change system settings | System Settings |

Approve Finder to let Claude click the desktop, the Dock, or a Finder window.

Claude's level of control also varies by app category: view only for browsers and trading platforms, click only for terminals and IDEs, and full access for most other apps. See [app permissions in Desktop](/docs/en/desktop#app-permissions) for what each level lets Claude do.

## How Claude works on your screen

Understanding the flow helps you anticipate what Claude will do and how to intervene.

### Background and full control

On macOS 15 or later with Claude Code v2.1.340 or later, you can keep using your Mac while Claude works in the background. Otherwise, Claude takes full control of your screen while it works.

If Claude is working in the background and needs your whole screen, it asks to take full control unless your earlier approval still applies. To let Claude take full control without asking, run `/config` and change the **How Claude uses the apps you allow** setting to **Full control**.

### One session at a time

Only one session at a time can use your computer. A session takes a lock at its first computer use action and releases it when the session exits, not when the task finishes. A second session's computer use fails with an error naming the session that holds the lock. Exit that session first.

### Apps are hidden when Claude has full control of your screen

When Claude has full control of your screen, other visible apps are hidden so Claude interacts with only the approved apps. Your terminal window stays visible so you can watch the session. The terminal window is excluded from screenshots.

When Claude finishes the turn, hidden apps are restored automatically.

### Screenshots are downscaled automatically

Claude Code downscales large screenshots before sending them to the model. If on-screen text or controls are too small for Claude to read after downscaling, increase their size in the app.

### Stop at any time

To stop Claude, press `Esc` in the terminal. When Claude has [full control](#background-and-full-control) of your screen, you can also press `Esc` in an approved app. If Claude keeps working, press `Ctrl+C` in the terminal.

## Safety and the trust boundary

> [!WARNING]
>
> Unlike the [sandboxed Bash tool](/docs/en/sandboxing), computer use runs on your actual desktop with access to the apps you approve. Claude checks each action and flags potential prompt injection from on-screen content, but the trust boundary is different. See the [computer use safety guide](https://support.claude.com/en/articles/14128542) for best practices.

The built-in guardrails reduce risk without requiring configuration:

* **Per-app approval**: Claude can only control apps you've approved in the current session.
* **Sentinel warnings**: apps that grant shell, filesystem, or system settings access are flagged before you approve.
* **Terminal excluded from screenshots**: Claude never sees your terminal window, so on-screen prompts in your session can't feed back into the model.
* **Escape**: press `Esc` in the terminal to [stop Claude](#stop-at-any-time).
* **Lock file**: only one session can control your machine at a time.

## Example workflows

These examples show common ways to combine computer use with coding tasks.

### Validate a native build

After making changes to a macOS or iOS app, have Claude compile and verify in one pass:

```text theme={null}
Build the MenuBarStats target, launch it, open the preferences window,
and verify the interval slider updates the label. Screenshot the
preferences window when you're done.
```

Claude runs `xcodebuild`, launches the app, interacts with the UI, and reports what it finds.

### Reproduce a layout bug

When a visual bug only appears at certain window sizes, let Claude find it:

```text theme={null}
The settings modal clips its footer on narrow windows. Resize the app
window down until you can reproduce it, screenshot the clipped state,
then check the CSS for the modal container.
```

Claude resizes the window, captures the broken state, and reads the relevant stylesheets.

### Test a simulator flow

Drive the iOS Simulator without writing XCTest:

```text theme={null}
Open the iOS Simulator, launch the app, tap through the onboarding
screens, and tell me if any screen takes more than a second to load.
```

If you send this prompt in the Desktop app, Claude opens the [iOS Simulator pane](/docs/en/desktop-ios-simulator).

## Differences from the Desktop app

This table compares computer use in the Desktop app and the CLI:

| Feature | Desktop | CLI |
| :- | :- | :- |
| Platforms | macOS and Windows | macOS only |
| Enable | Toggle in [Settings](/docs/en/desktop#enable-computer-use) | Enable `computer-use` in `/mcp` |
| Your denied apps | Set under **Denied apps** in [Settings](/docs/en/desktop#app-permissions) | Uses the Desktop app's list. Requires Claude Code v2.1.339 or later. |
| Auto-unhide toggle | Optional | Always on |

## Troubleshooting

### "Computer use is in use by another Claude session"

Another Claude Code session holds the lock, which it keeps until it exits. Exit that session. If the other session crashed, the lock is released automatically when Claude detects the process is no longer running.

### macOS permissions prompt keeps reappearing

macOS may require you to restart Claude Code after you grant Screen Recording. Quit Claude Code completely and start a new session.

If the prompt persists, open **System Settings > Privacy & Security > Screen Recording** and confirm your terminal app is listed and enabled.

### `computer-use` doesn't appear in `/mcp`

If `/mcp` doesn't list the `computer-use` server, check that [feature-flag fetching](/docs/en/env-vars#features-that-need-feature-flag-fetching) is on and that each of these is true:

* You're on macOS 14 or later. On Windows, use [computer use in Desktop](/docs/en/desktop#let-claude-use-your-computer) instead.
* Your plan [includes computer use](/docs/en/feature-availability#availability-by-subscription-plan). Run `/status` to confirm your subscription.
* You're authenticated through claude.ai. Computer use isn't available with third-party providers such as Amazon Bedrock, Google Cloud's Agent Platform, or Microsoft Foundry.
* You're in an interactive session. Computer use isn't available in non-interactive mode with the `-p` flag.
* On Team or Enterprise, you've updated to Claude Code v2.1.336 or later. Run `claude --version` to check, and [update Claude Code](/docs/en/setup#update-claude-code) if it's older.
* On Team or Enterprise, an Owner has turned on computer use for your organization. Ask an Owner to confirm that you have access, then start a new session. If `computer-use` is still missing, start another session.

## See also

* [Computer use in Desktop](/docs/en/desktop#let-claude-use-your-computer): the same capability with a graphical settings page
* [Claude in Chrome](/docs/en/chrome): browser automation for web-based tasks
* [MCP](/docs/en/mcp): connect Claude to structured tools and APIs
* [Sandboxing](/docs/en/sandboxing): how Claude's Bash tool isolates filesystem and network access
* [Computer use safety guide](https://support.claude.com/en/articles/14128542): best practices for safe computer use