# Explore the context window
Source: https://code.claude.com/docs/en/context-window

An interactive simulation of how Claude Code's context window fills during a session. See what loads automatically, what each file read costs, and when rules and hooks fire.

Claude Code's context window holds everything Claude knows about your session: your instructions, the files it reads, its own responses, and content that never appears in your terminal. The timeline below plays a full session from startup to compaction: what loads before you type, what each file read, rule, and hook adds as Claude works, and how a subagent keeps large reads out of your context. See [the written breakdown](#what-the-timeline-shows) for the same content as a list.

## What the timeline shows

* **Before you type anything**: CLAUDE.md, auto memory, MCP tool names, and skill descriptions all load into context. [AGENTS.md files](/docs/en/memory#agents-md) can load in place of CLAUDE.md. Your own setup may add more here, like an [output style](/docs/en/output-styles) or text from [`--append-system-prompt`](/docs/en/cli-reference#system-prompt-flags).
* **As Claude works**: each file read adds to context, [path-scoped rules](/docs/en/memory#path-specific-rules) load automatically alongside matching files, and a [PostToolUse hook](/docs/en/hooks-guide) fires after each edit.
* **The follow-up prompt**: a [subagent](/docs/en/sub-agents) handles the research in its own separate context window, so the large file reads stay out of yours. Only the summary and a small metadata trailer come back.
* **At the end of the session**: you run `/compact`, which replaces the conversation with a structured summary. Most startup content reloads automatically. See [what survives compaction](#what-survives-compaction) for what reloads and what gets summarized.

> [accordion] Token counts for each step
>
> Compare how many tokens each step adds in the timeline's example session. The counts are illustrative and vary with your CLAUDE.md size, MCP servers, and file lengths. For real numbers, [check your own session](#check-your-own-session).
>
> | Phase | What enters context | Example tokens |
> | :- | :- | -: |
> | Before you type | System prompt | 4,200 |
> | Before you type | Auto memory (`MEMORY.md`) | 680 |
> | Before you type | Environment info | 280 |
> | Before you type | MCP tool names | 120 |
> | Before you type | Skill descriptions | 450 |
> | Before you type | `~/.claude/CLAUDE.md` | 320 |
> | Before you type | Project CLAUDE.md | 1,800 |
> | First prompt | Your prompt | 45 |
> | As Claude works | Read `src/api/auth.ts` | 2,400 |
> | As Claude works | Read `src/lib/tokens.ts` | 1,100 |
> | As Claude works | Rule `api-conventions.md` | 380 |
> | As Claude works | Read `middleware.ts` | 1,800 |
> | As Claude works | Read `auth.test.ts` | 1,600 |
> | As Claude works | Rule `testing.md` | 290 |
> | As Claude works | Search for `refreshToken` | 600 |
> | As Claude works | Claude's analysis | 800 |
> | As Claude works | Edit `auth.ts` | 400 |
> | As Claude works | Prettier hook output | 120 |
> | As Claude works | Edit `auth.test.ts` | 600 |
> | As Claude works | Prettier hook output | 100 |
> | As Claude works | `npm test` output | 1,200 |
> | As Claude works | Claude's summary of its changes | 400 |
> | Follow-up prompt | Your follow-up prompt | 40 |
> | Follow-up prompt | Claude's call to the subagent | 80 |
> | Follow-up prompt | Subagent's summary | 420 |
> | Follow-up prompt | Claude's response | 1,200 |
> | End of the session | `!git status` and its output | 180 |
> | End of the session | `/commit-push` skill body | 620 |
>
> Before `/compact`, 22,225 tokens are in use. The subagent uses another 9,890 tokens in its own context window.
>
> After `/compact`, 10,195 tokens are in use: the "Before you type" rows, a 1,725-token conversation summary, and the `/commit-push` skill body.

## What survives compaction

When a long session compacts, Claude Code summarizes the conversation history to fit the context window.

| Mechanism | After compaction |
| :- | :- |
| System prompt and output style | Both still apply |
| Project-root CLAUDE.md and unscoped rules | Reloaded from disk |
| Auto memory | Reloaded from disk |
| Skill descriptions | Rebuilt from your current [skills](/docs/en/skills) and reloaded. Requires Claude Code v2.1.304 or later |
| [Git status snapshot](/docs/en/settings-reference#includegitinstructions) | If the session started with one, Claude Code reads a fresh one from your repository |
| The plan Claude wrote in [plan mode](/docs/en/permission-modes#analyze-before-you-edit-with-plan-mode) | Reloaded from disk |
| Rules with `paths:` frontmatter | Claude Code reloads them [on demand](/docs/en/memory#path-specific-rules) |
| A subdirectory's CLAUDE.md and `.claude/rules/` files | Claude Code reloads them [on demand](/docs/en/memory#how-claude-md-files-load) |
| Files Claude read or edited | On v2.1.345 or later, Claude gets the paths of up to five of the most recently modified files, so it can read them again |
| Invoked skill bodies | Added back up to a per-skill and a total [token limit](/docs/en/skills#skill-content-lifecycle); oldest dropped first |
| [Background commands](/docs/en/interactive-mode#background-bash-commands) and background [subagents](/docs/en/sub-agents#run-subagents-in-foreground-or-background) | Keep running. Claude Code reminds Claude which ones are still running so it doesn't start a duplicate |
| Context that hooks added earlier | Summarized with the rest of the conversation |
| [SessionStart hooks](/docs/en/hooks-guide#re-inject-context-after-compaction) that match the `compact` source | Claude Code runs them and adds their output to the compacted context |

If you see the `Referenced file` label and a file's name after compaction, Claude has only that file's path.

[Path-scoped rules](/docs/en/memory#path-specific-rules) and nested CLAUDE.md files load into the conversation history on demand, so compaction can summarize them away with everything else. To keep a rule across compaction, put it in the project-root `.claude/rules/` without `paths:` frontmatter, or move it to the project-root CLAUDE.md.

Skill bodies are added back after compaction, but large skills are truncated to fit the per-skill cap, and the oldest invoked skills are dropped once the total budget is exceeded. Truncation keeps the start of the file, so put the most important instructions near the top of `SKILL.md`.

## When your context fills up

Claude Code compacts automatically as you approach the [auto-compact window](/docs/en/model-config#context-window-and-auto-compaction), so a long conversation doesn't end your session. The automatic pass works the same way as the `/compact` step in the timeline. See [When context fills up](/docs/en/how-claude-code-works#when-context-fills-up) for what it preserves. For when Claude Code also compacts a conversation you leave idle, see [idle compaction](/docs/en/settings-reference#idlecompaction).

You can also act before the automatic pass runs:

* **Compact with a focus**: run `/compact` with instructions, like `/compact focus on the auth bug fix`, before starting a long new task. The summary keeps what you choose instead of what the automatic pass guesses is important.
* **Compact part of the conversation**: run `/rewind`, select a message, and choose **Summarize from here** or **Summarize up to here**. See [Rewind and summarize](/docs/en/checkpointing#rewind-and-summarize) for what each option keeps and how to guide the summary.
* **Compact earlier or later**: run [`/autocompact`](/docs/en/commands#all-commands) with a token count, like `/autocompact 500k`, to set how full the context window gets before the automatic pass runs. See [Set the auto-compact window](/docs/en/model-config#set-the-auto-compact-window) for accepted values and overrides.
* **Clear between tasks**: run `/clear` when switching to unrelated work. Old conversation crowds out the files you need next and costs tokens on every message.
* **Delegate large reads**: send research to a [subagent](/docs/en/sub-agents) so the file contents stay in its context window, not yours.

If you need a larger window rather than a smaller conversation, choose a model with a 1 million token context window. Fable models, Sonnet 5 and later, Haiku 5.5, Opus 4.6 and later, and Sonnet 4.6 support it. See [Extended context](/docs/en/model-config#extended-context) for availability by plan and how to select a `[1m]` model variant. To keep a session from compacting well before 1M, see [Compaction near 400K on a 1M model](/docs/en/model-config#compaction-near-400k-on-a-1m-model).

The point where automatic compaction runs depends on your model and configuration. See [Default auto-compact thresholds](/docs/en/model-config#default-auto-compact-thresholds) for the boundaries per model, and [Correct the window for a gateway or custom model ID](/docs/en/model-config#correct-the-window-for-a-gateway-or-custom-model-id) if Claude Code assumes the wrong window for your model ID, such as an [LLM gateway](/docs/en/llm-gateway) alias.

## Check your own session

The visualization uses representative numbers. To see your actual context usage at any point, run `/context` for a live breakdown by category with optimization suggestions, including which CLAUDE.md and auto memory files loaded. Run `/memory` to open and edit those files.

In [fullscreen mode](/docs/en/fullscreen), run `/context all` to see the per-file list.

## Related resources

For deeper coverage of the features shown in the timeline, see these pages:

* [Extend Claude Code](/docs/en/features-overview): when to use CLAUDE.md vs skills vs rules vs hooks vs MCP
* [Store instructions and memories](/docs/en/memory): CLAUDE.md hierarchy and auto memory
* [Subagents](/docs/en/sub-agents): delegate research to a separate context window
* [Best practices](/docs/en/best-practices#keep-cost-and-context-down): keep sessions focused and costs down
* [Prompt caching](/docs/en/prompt-caching): which actions invalidate the cached prefix
* [Reduce token usage](/docs/en/costs#reduce-token-usage): strategies for keeping context usage low