# Message your other Claude Code sessions
Source: https://code.claude.com/docs/en/cross-session-messaging

Let Claude list and message your other Claude Code sessions on this machine, and reach your sessions on other machines or in the cloud.

> [!NOTE]
>
> Cross-session messaging requires Claude Code v2.1.224 or later on macOS and Linux, including Linux inside WSL 2. On native Windows, it requires Claude Code v2.1.234 or later. When a session meets the requirements, messaging is on with nothing to enable. See [Availability](#availability) for provider requirements and how to confirm a session has it.

Cross-session messaging lets Claude deliver a message from one of your Claude Code sessions to another. When a change in one session breaks what another is building on, Claude can warn that session before you notice. When one session settles a question another is blocked on, Claude can send the answer across.

A message is a piece of text one Claude writes to another, never the sender's conversation history or files. To move a whole conversation or its context, [resume the session](/docs/en/sessions#resume-a-session) instead.

## When to use cross-session messaging

Use messaging when one of your sessions has something another session needs mid-task. Claude can send a message on its own when it sees the need, for example after making a change that affects work another session is doing, or you can ask it to send one. The common cases:

* **Hand over a finding**: when one session discovers a breaking change or makes a decision, Claude summarizes it for the session working on the affected area, instead of you re-explaining it there.
* **Coordinate parallel worktrees**: when sessions work the same repository in separate [worktrees](/docs/en/worktrees), Claude can tell the other sessions what landed.
* **Get status from long-running work**: have a migration or test run report back to the session you're watching, or ask it yourself from there. If that session is on this machine, Claude can also [ask it for one notice when it next goes idle or exits](#get-a-notice-when-another-session-goes-idle).
* **Message across machines**: reach one of your sessions on another machine or in the cloud.

## Message another session

When one of your sessions learns something another session needs, such as a finding, a status, or a decision, Claude passes it along instead of you copy-pasting between terminals. Claude discovers the target with `ListAgents` and sends with `SendMessage`, so you never call either tool yourself. Claude can decide to send a message without being asked, and you can also prompt for one.

To prompt one yourself, tell Claude what you want the other session to know or do. This example is a prompt you type, not a message Claude sends:

```text wrap theme={null}
Ask the session running in my other terminal whether the migration finished
```

Claude writes the actual message itself, so your prompt can leave the content to Claude. This prompt asks for a summary without dictating its wording, and what Claude sends varies:

```text wrap theme={null}
Explain what we just did to the session working on the payments API
```

To name the target yourself, mention the session in your prompt: type `@` followed by the first letters of the session's name and pick the session from the typeahead, the same way you [@-mention a subagent](/docs/en/sub-agents#invoke-subagents-explicitly). Requires Claude Code v2.1.232 or later. Claude Code inserts the mention, such as `@api-worker`, and tells Claude which session it names, so Claude can message that session without listing your sessions first. This prompt names the target with a mention:

```text wrap theme={null}
Let @api-worker know the schema migration finished
```

The typeahead lists your other live sessions on this machine. Two cases need more than the first letters of a name:

* **A session beyond this machine**: a cloud or Remote Control session appears in the typeahead only after Claude has listed or messaged your sessions beyond this machine, so ask Claude to list them first.
* **A name with a space or other characters outside letters, digits, hyphens, and underscores**: type it in double quotes, such as `@"release notes"`. When you pick the session from the typeahead, Claude Code inserts the quotes for you.

You can also type the mention without the picker. When more than one live session answers to the mentioned name, Claude asks you which one you mean before sending.

For what the message Claude writes looks like when it arrives, including an example of one, see [what a message looks like](#what-a-message-looks-like).

### Message delivery

The receiving Claude reads the message between tool calls during an active turn. When the receiving session is idle, Claude Code starts a new turn with the message.

A message from another session arrives as plain text. If it mentions a file or an [MCP resource](/docs/en/mcp#use-mcp-resources) with `@`, Claude sees the mention as written and Claude Code attaches nothing, whether the message starts a new turn or arrives during one. Claude can still open a mentioned path on the receiving machine with its own tools, subject to that session's permissions.

Claude Code refuses to send a message that is too large, too frequent, or addressed to a target it won't deliver to, for example:

* The message is [over the size cap](#limitations).
* A rapid burst to a session on this machine has reached [what that session's inbox accepts](#limitations).
* A session beyond this machine is [listed as unable to receive cross-session messages](#message-sessions-on-other-machines).
* The reply target on this machine fails a safety check, such as a symlinked target. [Refusing to send a cross-session message](/docs/en/errors#refusing-to-send-a-cross-session-message) lists these checks.

When another session sends a message with the `SendMessage` tool, the receiving session checks the message against its own [inbound controls](#control-inbound-messages). The check ends in one of three outcomes:

* **Delivered**: Claude Code passes the message to the receiving Claude.
* **Held**: Claude Code sets the message aside, and delivers it when you approve it or when a later permission mode or settings change allows it.
* **Refused**: Claude Code drops the message without delivering it.

Once delivered, the message counts toward [usage](/docs/en/costs) like a prompt you type. The receiving Claude can reply to the sender with `SendMessage`, except in the cases under [Replies from other machines and cloud sessions](#replies-from-other-machines-and-cloud-sessions) and [Refuse messages or remove the `SendMessage` tool](#turn-off-cross-session-messaging).

Permission boundaries stay per-session. Claude is instructed never to ask another session for an action that was denied or blocked in its own session, or that its own permission settings would block, and to route that work back to you instead. On the receiving side, the [receiving session's own permission prompts and rules still apply](#how-a-session-treats-an-incoming-message) to anything the message asks for.

### Get a notice when another session goes idle

Claude can ask one of your sessions on this machine to send back one notice when that session next goes idle or exits. Idle here means the session finished a turn with nothing queued. Use it when you're waiting on a long task in another session and want to hear when it's done instead of checking. Requires Claude Code v2.1.236 or later in both sessions.

#### Ask for a notice

Tell Claude what you're waiting on. This prompt asks for a notice from the migration session:

```text wrap theme={null}
Tell me when the migration session finishes what it's working on
```

Claude subscribes with the `SendMessage` tool's `notify_when_idle` input, either attached to a message it's sending anyway or on its own. On its own, Claude Code subscribes without starting a turn or spending tokens in the watched session, and sends the notice right away if that session is already idle. Attached to a message, Claude Code delivers the message first and sends the notice later.

#### What each session shows

The watched session shows a line saying another process asked to be told when the session is next idle. The asking session shows the notice as a line naming the watched session. The line can include the time that session's turn finished and a one-line status from that turn. If the asking session is idle, Claude Code starts a new turn with the notice.

#### Limits

If no notice arrives within 12 hours, Claude Code drops the subscription and tells Claude, so it doesn't keep waiting.

Each side's [inbound controls](#control-inbound-messages) apply to a notice like a message:

* **`refuse` on either side**: nothing arrives. The watched session drops the request without recording or answering it, so the subscription expires unanswered after 12 hours, and an asking session with `refuse` never subscribes.
* **`hold` on either side**: the notice arrives with less. The watched session leaves the one-line status out, and the asking session shows the notice in your transcript without delivering it to Claude.

Only the Claude in your main conversation can subscribe, and only to your sessions on this machine. When Claude asks for a notice from any other target, such as a teammate, a subagent, or a session beyond this machine, Claude Code refuses the whole call, including any message attached to it.

### See which sessions Claude can reach

Claude finds a message's target on its own, so you don't need to run anything before asking it to send. To see for yourself which sessions Claude can reach, run the `/list-agents` command. The first line, when present, is this session's own name, the one your other sessions use to message it. The rows below it are the sessions Claude can reach:

* **Subagents**: agents running inside the current session.
* **Teammates**: this session's own [agent team](/docs/en/agent-teams) teammates.
* **Your other local sessions**: Claude Code sessions running on the same machine, including [background sessions](/docs/en/agent-view). A session appears only when it binds an [inbox socket](#the-sessions-inbox-socket).
* **Your [cloud sessions](/docs/en/claude-code-on-the-web)**: shown while this session is connected to [Remote Control](/docs/en/remote-control).
* **Your Remote Control sessions on other machines**: shown while this session is connected to [Remote Control](/docs/en/remote-control), and labeled `Remote Control`. Claude Code shows `offline` as the status of a session whose Remote Control connection has dropped.

While this session is connected to [Remote Control](/docs/en/remote-control), Claude Code withholds some details of your local sessions from the `/list-agents` output, without changing what Claude itself sees when it looks for a session to message:

* **Working directories**: it leaves out each local session's working directory.
* **Session names**: it leaves out any session name it can't attribute to a person, so a row left with no name reads `(unnamed session)`.
* **The first line**: it leaves out the line with this session's own name unless you typed that name at this terminal, with `--name` or with `/rename` and the name, since you launched or last resumed the session.

When the output lists anything, it ends with a note saying details were withheld. Running `/rename` followed by an unused name at a session's own keyboard gives that session a name that appears in the output.

A session answers to the name you set with the [`/rename`](/docs/en/commands) command or the [`--name`](/docs/en/cli-reference#cli-flags) flag. When you don't set one, Claude Code names the session itself. For an interactive session, that is the name shown in [listings of running sessions](/docs/en/sessions#name-your-sessions).

Unless this session is connected to Remote Control, Claude Code shows each local session's working directory in the `/list-agents` output, so you can tell same-named sessions apart when they run in different directories. Claude addresses the message in one of two ways, depending on how many live sessions answer to the name:

* **One session answers to the name**: Claude Code delivers the message on the name alone.
* **Several sessions share the name, or Claude Code couldn't check everywhere your sessions run**: Claude adds a short identifier to each row of its listing and uses the identifier in the address.

### Message sessions on other machines

How a message travels, and whether it passes through Anthropic servers, depends on where the target session runs:

| Where the other session runs | How the message travels |
| :- | :- |
| On this machine | Over a per-session socket on macOS and Linux, or a per-session named pipe on native Windows, never through Anthropic servers |
| On another of your machines | Through Anthropic servers, arriving over that machine's [Remote Control](/docs/en/remote-control) connection |
| In the [cloud](/docs/en/claude-code-on-the-web) | Through Anthropic servers, straight to the cloud session |

Starting a conversation with a session on another of your machines requires Claude Code v2.1.225 or later.

A session's row in [the listing](#see-which-sessions-claude-can-reach) can show a condition that changes what happens when Claude messages that session:

* **`offline`**: that session's Remote Control connection has dropped. The message goes through, but arrives only after that session's machine reconnects.
* **`can't receive cross-session messages (off in that session)`**: messaging [isn't available](#availability) in that session, or its [`crossSessionInbound`](/docs/en/settings-reference#crosssessioninbound) value is `refuse`. Claude Code refuses a message to that session before the message leaves this machine. The result under Claude's `SendMessage` call begins `Not sent` and names the reason. Once the cause is fixed in that session, a later listing no longer shows this condition, and Claude can message that session.

A session inside a container and a session on the host can't reach each other. Two sessions inside the same container can still message each other, including on a [self-hosted runner](/docs/en/self-hosted-environments). A session inside WSL 2 and a native Windows session on the same computer can't reach each other either.

To require your approval before Claude's messages go beyond this machine, set [`isolatePeerMachines`](#require-approval-for-cross-machine-messages).

#### Replies from other machines and cloud sessions

A [cloud session](/docs/en/claude-code-on-the-web), including one on a [self-hosted runner](/docs/en/self-hosted-environments), can't use `SendMessage` to answer a message from another machine, even when the message carries a [reply address](#what-a-message-looks-like). The message still arrives. Read the cloud session's response in its transcript at [claude.ai/code](https://claude.ai/code).

To receive a reply from a session on another of your machines, connect your session to Remote Control before Claude sends. Otherwise the message carries no [reply address](#what-a-message-looks-like), and the receiving Claude can't answer it.

## How a session treats an incoming message

When session A messages session B, Claude Code tells B's Claude that the message came from another session, not from you, and limits what the message can do:

* **It can't approve anything**: a message from another session never counts as your consent, so it can't answer a pending permission prompt on your behalf.
* **Commands don't run**: a command in the message's text, such as `/compact`, arrives as plain text. Claude Code never executes it.
* **Permissions still apply**: when Claude acts on the message, Claude Code checks Claude's tool calls against the receiving session's permission mode and rules.

### What a message looks like

When a message arrives, Claude Code shows it in the conversation as a dim one-line preview, and the preview line stays in the conversation afterward. The preview carries the sender's name and the first line of the message, cut with `…` when it's long, such as `› Message from @api-worker: Schema migration finished (ctrl+o to expand)`.

Any of these shows you the full text:

* Press `Ctrl+O` to open the [transcript viewer](/docs/en/interactive-mode#transcript-viewer) and read the full text under the sender's session name.

  If Claude is busy and hasn't received the message yet, scroll to the end of the transcript, where the message is listed under `Waiting to be delivered`. Requires Claude Code v2.1.309 or later.

* In [fullscreen rendering](/docs/en/fullscreen#use-the-mouse), click a preview line that leaves part of the message out to expand it in place.

* In a session started with [`--verbose`](/docs/en/cli-reference#cli-flags), Claude Code shows the full text instead of the preview.

The preview shortens only what you see. Whether or not you expand it, Claude reads the full message.

Claude receives the message with the sender's name and a reply address, except for a [one-way cross-machine message](#message-sessions-on-other-machines), which carries no reply address.

This example is a message one Claude wrote to another, as its full text reads when you expand it:

```text wrap theme={null}
Schema migration finished
The new column is tenant_id, and rebasing on main is safe now.
```

### Control inbound messages

Set [`crossSessionInbound`](/docs/en/settings-reference#crosssessioninbound) to choose what a session does with these messages:

* Messages that your other sessions send with the `SendMessage` tool or [through the desktop app](/docs/en/desktop#work-across-sessions)
* Messages posted to the session's [inbox socket](#the-sessions-inbox-socket)

The setting takes the following values:

| Value | Behavior |
| :- | :- |
| `accept` | Claude Code delivers each message to Claude |
| `hold` | Claude Code shows a notice for each message and doesn't deliver it. If an `accept` later applies, per the [precedence rules](/docs/en/settings-reference#crosssessioninbound), Claude Code releases the held messages |
| `refuse` | Claude Code drops each message without delivering it |

Beyond editing a settings file, you can select the value in the `/config` row **Messages from your other sessions**. Claude Code writes the value you select to your user settings. The row requires Claude Code v2.1.232 or later and doesn't appear while managed settings or the `--settings` flag sets the key, since a user-settings value wouldn't apply then. Claude Code rejects the `/config crossSessionInbound=value` shorthand for this key.

When no value applies under the [precedence rules](/docs/en/settings-reference#crosssessioninbound), Claude Code decides per message from the two sessions' permission modes, with exceptions such as messages [refused in some Agent SDK apps](#non-interactive-sessions). It groups sessions that [bypass permission prompts](/docs/en/permission-modes#skip-all-checks-with-bypasspermissions-mode) into one class, and every other session into the other. Plan mode counts as bypassing in interactive terminal sessions with bypass permissions available, and [auto](/docs/en/permission-modes#eliminate-prompts-with-auto-mode), `acceptEdits`, and `dontAsk` count as prompting:

* **The receiving session prompts for permissions**: Claude Code delivers each message. It holds one for your approval only when the sending session identifies itself as bypassing permission prompts.
* **The receiving session bypasses permission prompts**: Claude Code holds each message for your approval by default. It delivers one when the sending session identifies itself as also bypassing.

When the default holds a message in an interactive terminal session, Claude Code opens an approval dialog there. The dialog shows the sender and a preview:

* **Approve** delivers that one message to Claude.
* **Deny**, or dismissing the dialog, drops it.
* When the dialog stays unanswered past the [`dialogExpiry`](/docs/en/settings-reference#dialogexpiry) deadline, Claude Code closes it and drops the message. The deadline defaults to five minutes.
* While no terminal is attached to a [background session](/docs/en/agent-view), Claude Code leaves the dialog open past the deadline. After you attach, if the dialog stays unanswered for a full deadline period, Claude Code closes it and drops the message.
* If this session's permission-mode class changes while messages are held, Claude Code re-applies the inbound rules, delivers the messages they now accept, and shows a notice.

The Desktop app can't show the approval dialog, so a held message waits until the `dialogExpiry` deadline, as in [non-interactive sessions](#non-interactive-sessions).

Claude Code holds at most 100 messages, and past that drops the oldest.

### Non-interactive sessions

Claude Code binds an inbox socket for a [`claude -p`](/docs/en/headless) session like an interactive one, so a long-running `-p` worker can receive messages and appears in the listing. When you start a session in [bare mode](/docs/en/headless#start-faster-with-bare-mode), Claude Code doesn't bind the socket, so that session can't receive messages and doesn't appear in the agent list.

A `-p` session can't show the approval dialog. When the [inbound default](#control-inbound-messages) holds a message there, Claude Code keeps it for the same [`dialogExpiry`](/docs/en/settings-reference#dialogexpiry) deadline the dialog uses, five minutes by default:

* **Before the deadline**: if a mode or settings change allows the message, Claude Code delivers it.
* **Past the deadline**: Claude Code drops the message and reports it as expired to a sender it can reach.

Set `dialogExpiry` to `"never"` to keep default-held messages until the session ends. A message held by an explicit `hold` setting doesn't expire; Claude Code delivers it when an `accept` later applies.

To let a `-p` worker take messages unattended, set [`crossSessionInbound`](/docs/en/settings-reference#crosssessioninbound) to `accept` in one of these places:

* **The worker's `--settings` value**: the worker takes messages even when the project's `.claude/settings.json` sets `hold` or `refuse`. A `hold` or `refuse` in managed settings or `.claude/settings.local.json` still applies.
* **Your `~/.claude/settings.json`**: the value applies to your other sessions too and doesn't override a project's `hold` or `refuse`

> [!NOTE]
>
> To let an [Agent SDK](/docs/en/agent-sdk/overview) app on macOS or Linux receive messages from sessions whose config directory differs from the app's, set `crossSessionInbound` to `accept` in the SDK's [`settings` option](/docs/en/agent-sdk/typescript#options). Claude Code v2.1.349 and later can refuse those messages when your app sets [`CLAUDE_CONFIG_DIR`](/docs/en/env-vars) and excludes the `user` [setting source](/docs/en/agent-sdk/claude-code-features#control-filesystem-settings-with-settingsources). Use `accept` only when you trust the sessions that can message the app.

### The session's inbox socket

Read this section when a session you expect isn't in the agent list, when you want a script or hook to post into a session, or when a sandboxed command can't reach the socket.

Claude Code binds an inbox socket for each session with cross-session messaging enabled, where other sessions on the machine deliver messages. The socket is a Unix domain socket on macOS and Linux, including Linux inside WSL 2, and a named pipe on native Windows. For which session kinds bind one, see [Non-interactive sessions](#non-interactive-sessions).

You can find the socket's path in two places:

* `/status` shows it in the `Peer address` row. The path is prefixed with `uds:`.
* Claude Code exports it to [hooks](/docs/en/hooks) and Bash commands as the [`CLAUDE_CODE_MESSAGING_SOCKET`](/docs/en/env-vars#variables) environment variable:
  * In a session that starts with messaging on, Claude Code exports the variable before any hook runs, including `SessionStart`.

On macOS and Linux, Claude Code restricts the socket to your operating-system user. On native Windows, it instead requires each connection to authenticate first with a key that only your operating-system user can read. Either way, on a shared machine another user's sessions can't deliver to it.

On macOS and Linux, Claude Code also refuses to create the socket in a directory it can't accept, for example one that another user owns, and uses a private per-user directory, `/tmp/cc-socks-<uid>`, instead. When it can't accept any directory, the session runs without an inbox: Claude Code shows a notice, `/status` shows `unavailable` and the reason in its `Peer address` row, and the [`--debug`](/docs/en/cli-reference#cli-flags) log records the full refusal.

#### Post to the inbox socket from a script

Claude Code exports a token for the session's inbox socket as the [`CLAUDE_CODE_MESSAGING_TOKEN`](/docs/en/env-vars#variables) environment variable. A script posting to its own session's socket can send `{"type":"auth","token":"<token>"}` as the first line of its connection, where `<token>` is the value of `CLAUDE_CODE_MESSAGING_TOKEN`. Whether Claude Code requires the line depends on the platform:

* **macOS and Linux, including WSL 2**: the line is optional.
* **Native Windows**: the line is required. Claude Code closes any connection whose first line isn't a valid auth line and delivers nothing from that connection.

Open the connection only when the message you're posting is ready. Claude Code closes a connection that hasn't sent a complete line within 30 seconds, so capture a slow command's output first and then open the connection to send it.

Claude Code runs messages arriving on the socket through the same [inbound controls](#control-inbound-messages) as any other peer message, with one exception and one prerequisite:

* **Own-child messages**: when no `crossSessionInbound` value applies, Claude Code delivers a message it verifies came from the session's own child processes, such as a hook or Bash command posting back to its own session's socket.
  * On Linux, including inside WSL 2, Claude Code can verify by process evidence even for a child that has already exited. On macOS it can verify that way only while the posting process is still running, and in a container where Claude Code runs as process ID 1 it has no process evidence at all. On native Windows it also has none.
  * On macOS after the posting process has exited and in containers where Claude Code runs as process ID 1, that process evidence is missing, and Claude Code instead verifies a child that sent the session's exported [`CLAUDE_CODE_MESSAGING_TOKEN`](/docs/en/env-vars#variables) in the auth line that opened its connection. On native Windows, that token is the only way Claude Code verifies an own-child message.
  * When Claude Code can verify neither way, it treats the message like any other that asserts no permission class, so a session that bypasses permission prompts holds it for your approval.
* **Sandboxed sessions**: control whether a Bash command can reach the socket from inside the [sandbox](/docs/en/sandboxing) with the sandbox's Unix-socket settings, [`sandbox.network.allowAllUnixSockets` and `sandbox.network.allowUnixSockets`](/docs/en/settings-reference#sandbox-settings).

#### Revoke a messaging token you shared by accident

To revoke a [`CLAUDE_CODE_MESSAGING_TOKEN`](/docs/en/env-vars#variables) that you pasted or uploaded somewhere, restart the computer that Claude Code runs on. The token can still work after you exit Claude Code, because sessions can keep running in the [background](/docs/en/agent-view).

## Restrict cross-session messaging

You can require your approval before Claude's `SendMessage` tool reaches a cloud session or a Remote Control session on another machine. You can also refuse the messages your other sessions send with that tool, or remove the tool from a session.

### Require approval for cross-machine messages

Set [`isolatePeerMachines`](/docs/en/settings-reference#isolatepeermachines) to `true` to require your explicit approval before Claude's `SendMessage` reaches a session beyond this machine:

```json theme={null}
{
  "isolatePeerMachines": true
}
```

With this set, Claude Code asks for your approval before Claude's message to a session beyond this machine leaves, even in `bypassPermissions` mode, which skips ordinary permission prompts. A checked-in `.claude/settings.json` can turn the requirement on but not off. The `--settings` flag or another [higher-precedence source](/docs/en/settings-reference#isolatepeermachines) can override that file's `true`.

### Refuse messages or remove the `SendMessage` tool

To limit what a session receives or what Claude sends, use either or both controls:

* **Incoming messages**: set `crossSessionInbound` to `refuse`, and Claude Code discards [the messages this setting covers](#control-inbound-messages). A `refuse` in `.claude/settings.local.json` applies over every other source. The `--settings` flag and [other sources](/docs/en/settings-reference#crosssessioninbound) can override a `refuse` in `.claude/settings.json` or your user settings.
* **Sending and listing**: to remove the `SendMessage` and `ListAgents` tools, add [permission deny rules](/docs/en/permissions#match-all-uses-of-a-tool) naming them.

Administrators can set the deny rules and the `refuse` value for an organization in [managed settings](/docs/en/managed-settings):

```json theme={null}
{
  "permissions": {
    "deny": ["SendMessage", "ListAgents"]
  },
  "crossSessionInbound": "refuse"
}
```

With this in place, Claude Code still binds each session's inbox socket, but drops every message that arrives on it without delivering anything to Claude. Denying `SendMessage` also removes messaging to subagents and agent-team teammates, since the same tool serves both. A refusing session shows no visible change, in its own `/status` or in the listings of other sessions on the same machine, so to confirm it, check the settings files that apply to that session rather than its status.

## Availability

Cross-session messaging requires Claude Code v2.1.224 or later on macOS, Linux, and WSL 2, and v2.1.234 or later on native Windows. Availability, and which sessions Claude can message, also depend on your operating system, provider, and configuration:

* **Operating system**: available on macOS, Windows, and Linux, including Linux inside WSL 2.

* **Sessions on this machine**: available on every provider, including Amazon Bedrock, Claude Platform on AWS, Google Cloud's Agent Platform, and Microsoft Foundry, and in sessions that run with [feature-flag fetching](/docs/en/env-vars#features-that-need-feature-flag-fetching) off. On those providers, and with flag fetching off, same-machine messaging requires Claude Code v2.1.248 or later. Claude Code delivers these messages over a [per-session socket on your machine](#the-sessions-inbox-socket), never through Anthropic servers.

  To stop a session from receiving them, set [`crossSessionInbound`](#turn-off-cross-session-messaging) to `refuse`.

* **Sessions beyond this machine**: Claude finds your [cloud sessions](/docs/en/claude-code-on-the-web) and your sessions on other machines from a session that is connected to Remote Control, which needs a claude.ai sign-in as this session's active authentication and the other [Remote Control requirements](/docs/en/remote-control#requirements). Claude can't find those sessions with an API key or on Amazon Bedrock, Claude Platform on AWS, Google Cloud's Agent Platform, and Microsoft Foundry.

To check a session, type `/list-agents`, also available as `/peers`. The result separates a session that doesn't have the feature from a session where something narrower blocked a message, such as a missing `SendMessage` tool or a refused send:

* **`/list-agents` isn't recognized**: the session doesn't have cross-session messaging. Work through the requirements above, starting with `claude --version` for the version requirement.
* **`/list-agents` works but a send didn't arrive**: messaging is on, and something narrower applies:
  * **Deny rules**: a [permission deny rule](#turn-off-cross-session-messaging) removes the `SendMessage` and `ListAgents` tools.
  * **Inbound controls**: the [receiving session's inbound controls](#control-inbound-messages) can hold or drop what you send it.
  * **Cloud session missing**: a cloud session appears only while this session is connected to [Remote Control](/docs/en/remote-control).
  * **Other-machine session missing**: a session on another of your machines appears only when it runs with [Remote Control](/docs/en/remote-control) and this session is connected as well.
  * **Other-machine session `offline`**: a message to a session listed as `offline` goes through, but [arrives only after that session's machine reconnects](#message-sessions-on-other-machines).
  * **Cloud or other-machine session `can't receive cross-session messages`**: a message to a session listed with this condition [doesn't leave this machine](#message-sessions-on-other-machines), and the result under `SendMessage` begins `Not sent`.
  * **Long exchange between sessions**: if an exchange [paused or stopped after many replies](#limitations), type a prompt in the sending session to resume it.
  * **Older cloud or other-machine session missing**: Claude Code reads those session lists newest first and stops after a bounded number of pages, so Claude can't message a session that fell past them by name.

In a session with messaging, `/status` also shows a `Peer address` row with the session's own inbox address, or `unavailable` and the reason when Claude Code [couldn't set up an inbox](#the-sessions-inbox-socket).

## Limitations

The limits here are properties of the messaging channel itself and apply wherever the feature runs. For platform and provider gaps, see [Availability](#availability) instead.

* **Plain text only**: Claude sends only plain text across sessions. Structured [agent team](/docs/en/agent-teams) protocol messages stay within a team.
* **Same-machine message size is capped**: Claude Code refuses a message to a session on this machine once its serialized form passes about a million characters. The refusal [names the exact sizes](/docs/en/errors#message-too-large-for-cross-session-delivery). Nothing reaches the receiving session.
* **Rapid bursts to one session are refused at the sender**: once a rapid burst of messages to a session on this machine reaches what that session's inbox accepts, Claude Code refuses further sends in the sending session. The [refusal names the burst](/docs/en/errors#too-many-messages-to-this-session-just-now) and tells Claude to batch the rest into one message or wait.
* **Message loops are throttled**: in the receiving session, Claude Code rate-limits repeated messages per sender, drops identical repeats arriving within a short window, and queues at most 50 accepted messages for Claude to read.
* **Slower loops on this machine can continue**: two sessions that answer each other slowly enough not to be throttled can exchange thousands of messages without a prompt from you, and each delivered message [counts toward usage](#message-delivery). To stop the exchange, end one of the sessions or [stop it from receiving messages](#turn-off-cross-session-messaging). To end a [background session](/docs/en/agent-view#attach-to-a-session), attach to it and run `/stop`.
* **Sending can pause after a long exchange**: if a session's `SendMessage` result begins `Not delivered: this session keeps answering other sessions`, type a prompt in that session to resume sending.
* **Some long reply chains can be cut off**: when a chain of replies grows long, delivery can stop, for example in a chain that includes a session [beyond this machine](#message-sessions-on-other-machines). To continue the exchange, type a prompt in one of the sessions in the chain.

## Related resources

* [Subagents](/docs/en/sub-agents#resume-subagents) and [agent teams](/docs/en/agent-teams#messages-between-agents): messaging within a single session or team
* [Background agents](/docs/en/agent-view): dispatch and monitor the parallel sessions you might message
* [Remote Control](/docs/en/remote-control): connect this session to reach your sessions on other machines
* [Channels](/docs/en/channels): push external events, such as CI results or chat messages, into a session
* [Settings](/docs/en/settings-reference#all-settings): `crossSessionInbound`, `isolatePeerMachines`, and `dialogExpiry`
* [Permission modes](/docs/en/permission-modes): the modes behind the inbound default's two classes
* [Tools reference](/docs/en/tools-reference): the `ListAgents` and `SendMessage` rows in the tools table
* [Run agents in parallel](/docs/en/agents): compare the ways Claude Code runs multiple agents