# Debug your configuration
Source: https://code.claude.com/docs/en/debug-your-config

Diagnose why CLAUDE.md, settings, hooks, MCP servers, or skills aren't taking effect. Use /context, /doctor, /hooks, and /mcp to see what actually loaded.

When Claude ignores an instruction or a feature you configured doesn't appear, the cause is usually that the file didn't load, it loaded from a different location than you expected, or another file overrode it. This guide shows how to inspect what Claude Code actually loaded so you can narrow down which applies.

For installation, authentication, and connectivity problems, see [Troubleshoot installation and login](/docs/en/troubleshoot-install) instead.

## See what loaded into context

The `/context` command shows everything occupying the context window for the current session. It breaks this down by category: system prompt, system tools, MCP tools, custom subagents with the source each loaded from, memory files, skills, and conversation messages. Run it first to confirm whether your `CLAUDE.md`, rules, or skill descriptions are present at all. The skills section in `/context` also includes [bundled skills](/docs/en/skills#bundled-skills), which `/skills` doesn't list.

In [fullscreen mode](/docs/en/fullscreen), `/context` collapses the per-item breakdown, so run `/context all` to expand it.

For detail on a specific category, follow up with the dedicated command:

| Command | Shows |
| :- | :- |
| `/memory` | Memory file locations across user and project scopes with the option to open each in your editor, plus access to saved memories and the auto memory toggle |
| `/skills` | Available skills from project, user, and plugin sources |
| `/hooks` | Active hook configurations |
| `/mcp` | Connected MCP servers and their status |
| `/permissions` | Resolved allow and deny rules currently in effect |
| `/doctor` | Setup checkup: installation health, invalid settings files, unused extensions, duplicate [subagent](/docs/en/sub-agents) names in the same directory, and checked-in `CLAUDE.md` content Claude can derive from the codebase, with proposed fixes |
| `/debug [issue]` | Enables debug logging for the session and prompts Claude to diagnose using the log output and settings paths |
| `/status` | Active settings sources, including whether managed settings are in effect |

If a memory file is missing from the `/context` breakdown, check its location against [how CLAUDE.md files load](/docs/en/memory#how-claude-md-files-load). Subdirectory `CLAUDE.md` files load on demand rather than at session start, so they don't appear in that breakdown.

If `/context` confirms the file loaded but Claude still isn't following a particular instruction, the issue is likely how the instruction is written rather than whether it loaded. CLAUDE.md works well for the kinds of guidance you'd give a new teammate, such as project conventions, build commands, and where files belong.

Adherence drops when an instruction is vague enough to interpret multiple ways, when two files give conflicting direction, or when the file has grown long enough that individual rules get less attention. [Write effective instructions](/docs/en/memory#write-effective-instructions) covers the specificity, size, and structure patterns that keep adherence high.

> [!NOTE]
>
> CLAUDE.md and permissions solve different problems. CLAUDE.md tells Claude how your project works so it makes good decisions. To block an action, use [permissions](/docs/en/permissions) or [hooks](/docs/en/hooks). A Bash or PowerShell permission rule can miss the same command written another way, so it [isn't a security boundary](/docs/en/permissions#bash-rule-limits).

## Check resolved settings

Settings merge across managed, user, project, and local scopes. Managed settings apply first when present. Among the rest, the closer scope overrides the broader one in the order local, then project, then user. Some settings can also be set by command-line flags or [environment variables](/docs/en/env-vars), which act as another override layer. When a setting doesn't seem to apply, the value you set is usually being overridden by another scope or an environment variable.

To find invalid settings files, run `claude doctor` from your terminal. It prints read-only installation and settings diagnostics without starting a session. For a full checkup that also proposes fixes and asks before applying them, run [`/doctor`](/docs/en/commands#all-commands) inside a session.

Run `/status` to see which settings sources are active, including whether managed settings are in effect. To understand which scope Claude Code uses for a given key, see [Settings precedence](/docs/en/settings#settings-precedence).

## Check MCP servers

Run `/mcp` to see your servers and their connection status. A server can be defined correctly but still not provide tools for a few common reasons:

* In an interactive terminal session, project-scoped servers in `.mcp.json` can require a one-time approval. If `/mcp` shows the server as pending approval, restart Claude Code and approve the server when asked. If you rejected the server when asked, run `claude mcp reset-project-choices`, then restart Claude Code and approve it.
* A server that fails to start shows as failed in `/mcp`. Relative file paths in `command` or `args` are a frequent cause, since they resolve against the directory you launched Claude Code from rather than the location of `.mcp.json`.
* A server that shows as connected but lists zero tools has started successfully but isn't returning a tool list. Select **Reconnect** from `/mcp`. If the count stays at zero, run `claude --debug=mcp` and read the server's stderr in the debug log at `~/.claude/debug/<session-id>.txt`.

For configuration locations and scope rules, see [MCP](/docs/en/mcp#mcp-installation-scopes).

## Check hooks

If a hook you defined doesn't appear when you run `/hooks`, check for these causes:

* The hook is defined in a standalone file. Hooks go under the `"hooks"` key in a [settings file](/docs/en/settings#settings-files).
* The `matcher` value is an array instead of a single string. Claude Code lists the entry as an invalid setting when you start an interactive session and in `claude doctor`. If the array is under `PreToolUse`, `PermissionRequest`, or `PreSkillShellCommand`, none of that file's other hooks load either.
* The hook is in a skill's frontmatter, and neither you nor Claude has invoked the skill yet in this session. Invoke it or ask Claude to, then run `/hooks` again. If the hook still doesn't appear, check for other causes, such as [frontmatter that didn't parse](/docs/en/skills#skill-not-triggering) or one of the [limits on skill hooks](/docs/en/hooks#limits-on-skill-hooks).

If the hook appears but doesn't fire, the matcher is the usual cause. Check it for these mistakes:

* The `matcher` field is a single string that uses `|` to match multiple tool names, for example `"Edit|Write"`. A `,` separator is equivalent, so `"Edit,Write"` matches the same tools. Before v2.1.191, a comma fell through to regex evaluation and the matcher never matched, so use `|` if you aren't on v2.1.191 yet.
* A misspelled tool name produces a matcher that matches nothing, so the hook fails silently.

When you edit `settings.json`, the change takes effect in the running session after a brief file-stability delay, even if you create the file or the project's `.claude/` folder itself after the session started. You don't need to restart. Before v2.1.257, Claude Code didn't detect edits in a `.claude/` folder created after the session started.

If `/hooks` still shows the old definition a few seconds after you save, run `/hooks` again to refresh the view. If `/hooks` shows the hook but it still doesn't fire, the next step is to watch hook evaluation live. Start a session with `claude --debug` and trigger the tool call. See [Debug hooks](/docs/en/hooks#debug-hooks) for the log format and [hooks troubleshooting](/docs/en/hooks-guide#limitations-and-troubleshooting) for common failure patterns.

## Test against a clean configuration

Start with [`claude --safe-mode`](/docs/en/cli-reference#cli-flags), which launches a session with your customizations disabled, including:

* `CLAUDE.md`
* Skills, plugins, and hooks
* MCP servers
* Custom commands and agents
* Custom output styles
* Custom keybindings
* Auto memory, workflows, custom themes, and LSP servers
* Status line and file-suggestion commands

Authentication, model selection, built-in tools, and permissions work normally. If the problem disappears in safe mode, you've narrowed the cause to one of the items you turned off. To find it, use the check for that item, such as [See what loaded into context](#see-what-loaded-into-context), [Check MCP servers](#check-mcp-servers), or [Check hooks](#check-hooks).

If your organization manages Claude Code, some managed configuration stays on in safe mode:

* The policy in managed settings
* Status line and file-suggestion commands set in managed settings
* Command, HTTP, prompt, and agent hooks set in managed settings
* Command, HTTP, prompt, and agent [hooks](/docs/en/plugins/components#hooks) in [force-enabled plugins](/docs/en/plugins/loading#find-where-a-plugin-is-enabled), in v2.1.326 or later
* [Your organization's mods](/docs/en/plugins/mods/admin#install-your-organizations-mods), in v2.1.326 or later

Safe mode turns off this managed configuration:

* Managed skills, `CLAUDE.md` files, and MCP servers
* Skills, agents, commands, and MCP servers in force-enabled plugins

If the problem persists in safe mode, or your settings themselves are suspect, start a session with none of your own configuration and check whether the problem follows.

**1. Create an empty directory and change into it**

In your shell, with no Claude Code session running, create the directory and move into it:

> [tab] Bash or Zsh
>
> ```bash theme={null}
> mkdir -p ~/claude-clean/empty && cd ~/claude-clean/empty
> ```

> [tab] PowerShell
>
> ```powershell theme={null}
> New-Item -ItemType Directory -Force "$HOME/claude-clean/empty" | Out-Null
> Set-Location "$HOME/claude-clean/empty"
> ```

**2. Start Claude Code with a clean configuration directory**

From the same shell, set [`CLAUDE_CONFIG_DIR`](/docs/en/env-vars) to a fresh directory in place of `~/.claude`, and pass [`--setting-sources user`](/docs/en/cli-reference#cli-flags) to turn off project configuration such as `.claude/settings.json`, `CLAUDE.md`, and `.mcp.json`:

> [tab] Bash or Zsh
>
> The variable applies to this one launch.
>
> ```bash theme={null}
> CLAUDE_CONFIG_DIR=~/claude-clean/config claude --setting-sources user
> ```

> [tab] PowerShell
>
> The variable stays set for the rest of this PowerShell session, so later `claude` launches in the same window keep using the clean directory. To return to your usual directory, run `Remove-Item Env:CLAUDE_CONFIG_DIR` before the next launch.
>
> ```powershell theme={null}
> $env:CLAUDE_CONFIG_DIR = "$HOME/claude-clean/config"
> claude --setting-sources user
> ```

On the first launch, you go through the first-run setup screens again, a sign that the clean configuration directory is in effect. Managed settings still apply, and [connectors](/docs/en/mcp#use-mcp-servers-from-claude-ai) still load if you log in with a claude.ai account.

**3. Reproduce the problem**

Repeat what triggered the problem in the clean session:

* **Problem gone**: the cause is in your user or project configuration. Copy `~/.claude.json` and the files in `~/.claude` into `~/claude-clean/config` one at a time. If none brings the problem back, go to your project directory in the same shell and start Claude Code without `--setting-sources user`. In Bash or Zsh, run `CLAUDE_CONFIG_DIR=~/claude-clean/config claude`. In PowerShell, the variable is still set, so run `claude`.
* **Problem persists**: the cause is outside your user and project configuration. Run `/status` in the session to check for managed settings, check your shell for [environment variables](/docs/en/env-vars), then see [Troubleshooting](/docs/en/troubleshooting).

## Check common causes

Most configuration surprises trace back to a small set of location and syntax rules. Check these before assuming a bug:

| Symptom | Cause | Fix |
| :- | :- | :- |
| Hook never fires | `matcher` is a JSON array instead of a string | Use a single string with `\|` to match multiple tools, for example `"Edit\|Write"`. See [matcher patterns](/docs/en/hooks#matcher-patterns). |
| Hook never fires | `matcher` uses `,` as a separator on a version before v2.1.191 | Claude Code v2.1.191 or later treats `,` as a list separator like `\|`. Earlier versions evaluate a comma as a literal character, so `"Edit,Write"` matches nothing. Use `\|` instead, or upgrade Claude Code. |
| Hook never fires | `matcher` value is lowercase, for example `"bash"` | Matching is case-sensitive. Tool names are capitalized: `Bash`, `Edit`, `Write`, `Read`. |
| Hook never fires | Hooks are defined in a standalone file instead of `settings.json` | There is no standalone hooks file for project or user config. Define hooks under the `"hooks"` key in `settings.json`. Only [plugins](/docs/en/plugins/components#hooks) load a separate `hooks/hooks.json`. See [hook configuration](/docs/en/hooks). |
| Permissions or hooks set globally are ignored | Configuration was added to `~/.claude.json` | `~/.claude.json` holds app state and UI toggles. `permissions`, `hooks`, and `env` belong in `~/.claude/settings.json`. These are two different files. |
| A `settings.json` value seems ignored | The same key is set in `settings.local.json` | `settings.local.json` overrides `settings.json`, and both override `~/.claude/settings.json`. See [settings precedence](/docs/en/settings#settings-precedence). |
| Skill doesn't appear in `/skills` | Skill file is at `.claude/skills/name.md` instead of in a folder | Use a folder with `SKILL.md` inside: `.claude/skills/name/SKILL.md`. |
| Skill appears in `/skills` but Claude never invokes it | Skill has `disable-model-invocation: true` in its frontmatter, or its description doesn't match how you phrase the request | Check the badge in `/skills`: a "user-only" label means Claude won't trigger it on its own. See [skill invocation](/docs/en/skills). |
| Subdirectory `CLAUDE.md` instructions seem ignored | Subdirectory files load on demand, not at session start | To load a subdirectory's `CLAUDE.md`, ask Claude to read another file in that subdirectory. See [when subdirectory files load](/docs/en/memory#how-claude-md-files-load). |
| Subagent ignores `CLAUDE.md` instructions | The built-in Explore and Plan agents skip `CLAUDE.md` at startup. A custom subagent loads it the same way the main conversation does, unless it has [`omitClaudeMd`](/docs/en/sub-agents#supported-frontmatter-fields) set in its definition | For Explore or Plan, restate the instruction in your delegating prompt. For a subagent that sets `omitClaudeMd`, remove the field. For any other custom subagent, put critical instructions in the agent file body, which becomes the agent's system prompt. See [what loads at startup](/docs/en/sub-agents#what-loads-at-startup). |
| Cleanup logic never runs at session end | No `SessionEnd` hook configured | Add a `SessionEnd` hook in `settings.json`. See the [hook events list](/docs/en/hooks#hook-events). |
| MCP servers in `.mcp.json` never load | File is under `.claude/`, or its servers sit under a top-level `servers` key, as in VS Code's `mcp.json`, instead of `mcpServers` | Project MCP config goes at the repository root as `.mcp.json`, not inside `.claude/`, with servers under the `mcpServers` key. See [MCP configuration](/docs/en/mcp). |
| MCP servers added under `mcpServers` in `settings.json` never appear | `settings.json` does not read an `mcpServers` key | Define project servers in `.mcp.json` at the repository root, or run `claude mcp add --scope user` for user-scoped servers. See [MCP configuration](/docs/en/mcp). |
| Project MCP server added but its tools don't appear | You haven't approved the server, or you rejected it when asked | Approve the server. See [Check MCP servers](#check-mcp-servers). |
| MCP server fails to start from some directories | `command` or `args` uses a relative file path | Use absolute paths for local scripts. Executables on your `PATH` like `npx` or `uvx` work as-is. |
| MCP server starts without expected environment variables | The server's config entry doesn't set them, and they aren't in the environment Claude Code passes to stdio servers: its own environment, minus the [variables it strips from subprocesses](/docs/en/monitoring-usage#administrator-configuration) | Set per-server `env` inside the server's `.mcp.json` entry, which doesn't depend on the launch environment or workspace trust. |
| `Bash(rm *)` deny rule doesn't block `/bin/rm` or `find -delete` | Bash rules match the literal command string, not the underlying executable; see [what a Bash rule doesn't match](/docs/en/permissions#bash-rule-limits) | Use a [PreToolUse hook](/docs/en/hooks-guide). |

## Related resources

For full reference on each configuration surface, see the dedicated page:

* **[`.claude` directory reference](/docs/en/claude-directory)**: every config file location and what reads it
* **[Settings](/docs/en/settings)**: which file to use and which value Claude Code uses; the [settings reference](/docs/en/settings-reference) has the full key list
* **[Hooks reference](/docs/en/hooks)**: event names, payloads, and `--debug` output format
* **[MCP](/docs/en/mcp)**: server configuration, approval, and `/mcp` output
* **[Troubleshoot installation and login](/docs/en/troubleshoot-install)**: `command not found`, PATH, and authentication problems
* **[Troubleshooting](/docs/en/troubleshooting)**: performance, hangs, and search issues