# Launch sessions from links
Source: https://code.claude.com/docs/en/deep-links

Open a Claude Code terminal session from a URL. Embed `claude-cli://` links in runbooks, alerts, and dashboards so a click opens Claude Code in the right repo with the right prompt.

A deep link is a `claude-cli://` URL that opens Claude Code in a new terminal window. The URL can carry a working directory and a prompt to pre-fill.

The prompt is populated but not sent until you press Enter. To make links open on a machine, first send a prompt in an interactive Claude Code session there, so that Claude Code [registers its `claude-cli://` handler](#registration-and-supported-platforms).

You can put a deep link anywhere that allows custom URL schemes, for example:

* An incident runbook step that opens the affected service's repo with a diagnostic prompt
* A monitoring alert or dashboard that links to an investigation prompt for a specific metric
* A CI failure notification that pre-fills the failing job's name

## How deep links work

The `claude-cli://` prefix is a custom URL scheme that Claude Code registers with your operating system, similar to how `mailto:` links open your email client. When you click a deep link:

1. The browser or app passes the URL to your operating system.
2. The operating system recognizes the `claude-cli://` prefix and starts Claude Code on your machine.
3. A new terminal window opens with Claude Code running in the directory the link specified, and the link's prompt text already in the input box.
4. You read the prompt, edit it if you want, and press Enter to send it.

The link itself can be hosted anywhere, but the session always opens locally on the computer where you clicked. See [Registration and supported platforms](#registration-and-supported-platforms) for which terminal emulator opens on each operating system.

The platform that displays the link must allow custom URL schemes. For what GitHub does with them and the workaround, see [The link renders as plain text instead of being clickable](#the-link-renders-as-plain-text-instead-of-being-clickable).

### What a launched session shows

When the session opens, a warning line below the input box reads `Prompt from an external link` and stays visible until you send or clear the prompt.

Permission rules and `CLAUDE.md` for the selected directory apply the same way as for any other session. Claude Code can ask you to trust the directory first.

## Build a link

A deep link starts with `claude-cli://open`, followed by optional query parameters. The minimal form opens Claude Code in your home directory with an empty prompt:

```text theme={null}
claude-cli://open
```

To try a link without putting it on a page, paste it into your browser's address bar or [open it from the shell](#open-a-link-from-the-shell).

Add parameters to control where the session starts and what the prompt box contains:

| Parameter | Description |
| - | - |
| `q` | Text to pre-fill in the prompt box. [URL-encode](https://developer.mozilla.org/en-US/docs/Web/JavaScript/Reference/Global_Objects/encodeURIComponent) the value. Use `%0A` for line breaks in multi-line prompts. Maximum 5,000 characters. |
| `cwd` | Absolute path to use as the working directory. Network and UNC paths are rejected, and so are paths that contain `..` segments or invisible or bidirectional control characters. |
| `repo` | A GitHub `owner/name` slug. Claude Code resolves it to a local clone it has seen before and starts there. If you have no matching clone, the session opens in your home directory instead. |

`cwd` and `repo` are [two ways to set the working directory](#choose-between-cwd-and-repo). If you pass both, `cwd` takes precedence and `repo` is ignored, even if the `cwd` path does not exist.

The following link points at a repository called `acme/payments` with a two-line diagnostic prompt. Replace `acme/payments` with your repository's `owner/name` slug when you build your own:

```text theme={null}
claude-cli://open?repo=acme/payments&q=Investigate%20the%20failed%20deploy%20of%20payments-api.%0ACheck%20recent%20commits%20to%20main%20and%20the%20last%20successful%20build.
```

Clicking it opens a new terminal window, starts Claude Code in your local clone of `acme/payments`, and fills the prompt box with the decoded text:

```text theme={null}
Investigate the failed deploy of payments-api.
Check recent commits to main and the last successful build.
```

You can edit the prompt before pressing Enter to send it. See [Choose between `cwd` and `repo`](#choose-between-cwd-and-repo) for how the local path is selected when you have multiple clones or worktrees.

### Choose between `cwd` and `repo`

Use `cwd` when everyone who clicks the link has the project at the same absolute path, such as a standardized devcontainer or VM image.

Use `repo` when the link is shared and each person clones to a different location. Claude Code resolves the slug to a local path as follows:

* `repo` opens the linked repository's clone or worktree where you most recently ran `claude`. Each time you run `claude` in a Git repository, Claude Code records that directory's path against the repository's GitHub `owner/name` slug. Claude Code tracks clones and worktrees separately.
* The link does not change which branch is checked out. The session opens in whatever state that directory is currently in.

The welcome header shows which path it picked so you can confirm the right clone opened.

## Examples

The sections below show two common ways to use a deep link: as a Markdown link in a document and as a command in a script or shell alias.

### Embed a link in a runbook

A deep link in a runbook gives whoever is triaging a one-click way to start investigating in the right repository with a prepared prompt. The platform that renders the runbook must allow custom URL schemes. GitHub-rendered Markdown does not allow `claude-cli://`, so a deep link in a GitHub README, issue, or wiki shows only its label with no clickable link. See [the troubleshooting note](#the-link-renders-as-plain-text-instead-of-being-clickable) for a workaround.

The prompt is part of the URL and must be URL-encoded. To produce the encoded value, pass your prompt text through `encodeURIComponent` in a browser console or any URL encoder.

The example below adds an investigation entry point to an incident runbook for a service called `web-gateway`:

```markdown theme={null}
## High 5xx rate on web-gateway

1. Acknowledge the page in PagerDuty.
2. [Open Claude Code in the gateway repo](claude-cli://open?repo=acme/web-gateway&q=5xx%20rate%20is%20elevated%20on%20web-gateway.%20Check%20recent%20deploys%2C%20error%20logs%20from%20the%20last%2030%20minutes%2C%20and%20open%20incidents%20in%20Linear.)
3. Post initial findings in #incident.
```

To use this in your own runbook, replace `acme/web-gateway` with your service's repository slug. Before engineers click step 2, their machine must have the [`claude-cli://` handler registered](#registration-and-supported-platforms), and they must have run `claude` in their local clone or worktree.

### Open a link from the shell

You can also open a deep link from a shell script, alias, or automation rather than by clicking it. Call your operating system's URL-opening command with the link as the argument. These commands rely on the handler that Claude Code [registers](#registration-and-supported-platforms) on the machine.

> [tab] macOS
>
> The built-in `open` command passes the URL to the registered `claude-cli://` handler:
>
> ```bash theme={null}
> open "claude-cli://open?repo=acme/payments&q=review%20open%20PRs"
> ```
>
> On success, a new terminal window opens with Claude Code running and the prompt pre-filled.

> [tab] Linux
>
> Most desktop environments provide `xdg-open`, which passes the URL to the registered handler:
>
> ```bash theme={null}
> xdg-open "claude-cli://open?repo=acme/payments&q=review%20open%20PRs"
> ```
>
> On success, a new terminal window opens with Claude Code running and the prompt pre-filled. If the shell reports that `xdg-open` isn't found, see [Troubleshooting](#xdg-open-is-not-found-on-linux).

> [tab] Windows
>
> In PowerShell, `Start-Process` passes the URL to the registered handler:
>
> ```powershell theme={null}
> Start-Process "claude-cli://open?repo=acme/payments&q=review%20open%20PRs"
> ```
>
> In `cmd.exe`, `start` treats its first quoted argument as a window title, so pass an empty title before the URL:
>
> ```cmd theme={null}
> start "" "claude-cli://open?repo=acme/payments&q=review%20open%20PRs"
> ```
>
> On success, a new terminal window opens with Claude Code running and the prompt pre-filled.

## Registration and supported platforms

Claude Code registers the `claude-cli://` handler with your operating system on macOS, Linux, and Windows when you do either of these:

* Send anything to an interactive `claude` session, such as a message or `/help`. Starting one and sending nothing doesn't register the handler.
* Start Claude Code in [agent view](/docs/en/agent-view), such as with `claude agents`, in a folder you've [trusted](/docs/en/permissions#project-allow-rules-and-workspace-trust)

Registration writes to user-level locations only:

| Platform | Handler location |
| - | - |
| macOS | `~/Applications/Claude Code URL Handler.app` |
| Linux | `claude-code-url-handler.desktop` under `$XDG_DATA_HOME/applications`, defaulting to `~/.local/share/applications` |
| Windows | `HKEY_CURRENT_USER\Software\Classes\claude-cli` |

The handler launches Claude Code in a detected terminal emulator. On macOS, Claude Code remembers the terminal from your most recent interactive session and reuses it, supporting iTerm2, Ghostty, kitty, Alacritty, WezTerm, and Terminal.app. On Linux it honors the `$TERMINAL` environment variable, then `x-terminal-emulator`, then a list of common emulators. On Windows it prefers Windows Terminal, then PowerShell, then `cmd.exe`.

To prevent registration entirely, set [`disableDeepLinkRegistration`](/docs/en/settings-reference#disabledeeplinkregistration) to `"disable"` in `settings.json`. To enforce this across an organization so users cannot re-enable it, set it in [managed settings](/docs/en/server-managed-settings) instead. Claude Code's `disableDeepLinkRegistration` setting covers `claude-cli://` links only.

## Open a VS Code tab instead of a terminal

The VS Code extension registers its own handler at `vscode://anthropic.claude-code/open`, which opens a Claude Code editor tab rather than a terminal window. See [Open a Claude Code tab from other tools](/docs/en/vs-code-settings#launch-a-vs-code-tab-from-other-tools) for that URL's parameters.

## Open a Claude Desktop session on an SSH connection

Claude Desktop handles its own `claude://` links. To open a Desktop session on a remote machine over SSH, see [Share links that open an SSH session](/docs/en/desktop-ssh-admin#open-an-ssh-session-from-a-link).

## Open a session in the Claude mobile app

To open the new-session page in the Claude app on iOS or Android, see [Start a session from a link](/docs/en/mobile#start-a-session-from-a-link).

## Troubleshooting

### Clicking the link does nothing

The handler likely isn't registered yet. In an interactive session, registration happens when you send something, not when the session starts. Start an interactive `claude` session on that machine, send any prompt, exit, and try the link again. If you are on Linux without a desktop environment, `xdg-open` may have nothing to dispatch to.

### xdg-open is not found on Linux

The `xdg-open` command is part of the `xdg-utils` package, which minimal server images, containers, and WSL distributions often leave out. Install `xdg-utils` with your distribution's package manager, for example `sudo apt install xdg-utils`, then run the command again. If the command then runs but nothing opens, `xdg-open` may have no desktop environment to dispatch to; see [Clicking the link does nothing](#clicking-the-link-does-nothing).

### The link renders as plain text instead of being clickable

Some Markdown renderers only allow `http` and `https` links and strip other URL schemes. GitHub does this in READMEs, issues, pull requests, and wikis: `[label](claude-cli://...)` renders as `label`, with no link and the URL removed. On these platforms, put the deep link in a code block so readers can see the URL and paste it into their browser's address bar.

### The session opens in my home directory instead of the repo

The `repo` parameter only resolves to clones Claude Code has already seen. Run `claude` inside the clone once so Claude Code records its path, or switch the link to use `cwd` with an absolute path.

### The link opens the wrong terminal

On macOS, start `claude` in your preferred terminal once and the next deep link will use it. On Linux, set the `$TERMINAL` environment variable to your preferred emulator's command name. On Windows, the order is fixed: install Windows Terminal if you want links to open there instead of a PowerShell or `cmd.exe` window.

## Learn more

These pages cover related ways to launch or extend Claude Code sessions:

* [Skills](/docs/en/skills): store a long runbook prompt as a `/skill` in the repo so the deep link's `q` parameter only has to name it
* [Non-interactive mode](/docs/en/headless): run Claude from a script and capture the output without opening a terminal