# Desktop application
Source: https://code.claude.com/docs/en/desktop

Reference for the Code tab in Claude Desktop: parallel sessions, diff review, app previews, computer use, connectors, and enterprise configuration.

In the Claude Desktop app, Claude Code is the **Code** tab. The app also has chat and [Cowork](https://claude.com/product/cowork), which handles longer agentic work. This page is the reference for the Code tab.

> [card] [Download for macOS](https://claude.ai/claude-code/desktop-download?platform=mac\&utm_source=claude_code\&utm_medium=docs)
>
> Universal build for Intel and Apple Silicon

> [card] [Download for Windows](https://claude.ai/claude-code/desktop-download?platform=win\&utm_source=claude_code\&utm_medium=docs)
>
> For x64 processors, and ARM64 on Windows 11

> [card] [Get Claude for Linux (beta)](/docs/en/desktop-linux)
>
> apt or .deb for Ubuntu and Debian

To install on Windows 10 with an ARM64 processor, download the [ARM64 installer](https://claude.ai/claude-code/desktop-download?platform=win-arm64\&utm_source=claude_code\&utm_medium=docs). On Linux, install with apt; see [Claude Desktop on Linux](/docs/en/desktop-linux).

After installing, launch Claude, sign in, and click the **Code** tab. For a walkthrough of your first session, see the [Get started guide](/docs/en/desktop-quickstart).

In the Code tab, each conversation is a **session** with its own chat history. The sidebar lists your sessions and lets you run several in parallel. Within a session you can:

* [Review and comment on diffs](#review-changes-with-diff-view), then [watch the resulting PR through CI](#monitor-pull-request-status)
* [Preview your running app](#preview-your-app) in the Browser pane while Claude verifies its own changes, and [open external sites](#browse-external-sites) alongside it
* Watch Claude [run and test your iOS app](/docs/en/desktop-ios-simulator) in the iOS Simulator pane
* [Arrange panes](#arrange-your-workspace) for the chat, diff, browser, terminal, and file editor side by side
* Ask a [side question](#ask-a-side-question-without-derailing-the-session) that uses the session's context without derailing it
* Let Claude [check on, message, or archive your other sessions](#work-across-sessions)
* [Connect external tools](#connect-external-tools) like GitHub, Slack, and Linear
* Let Claude [open apps and control your screen](#let-claude-use-your-computer)
* Run on your machine, in the [cloud](#run-long-running-tasks-in-the-cloud), or over [SSH](#ssh-sessions)

For [scheduled recurring work](/docs/en/desktop-scheduled-tasks), [keyboard shortcuts](#keyboard-shortcuts), or [sending tasks from your phone](/docs/en/mobile), see the linked pages and sections. If you already use the terminal-based CLI, see the [CLI comparison](#coming-from-the-cli) for what carries over.

## Start a session

Before you send your first message, choose the environment, project folder, and model in the row under the prompt box, and choose a permission mode:

* **Environment**: use the environment selector to choose where Claude runs. See [environment configuration](#environment-configuration).
  * If a new session shows the environment above the prompt box instead of under it, follow the [earlier layout's steps](#check-which-layout-you-have).
  * If the prompt box is in the middle of the window, follow the [centered prompt box steps](#start-a-session-from-a-centered-prompt-box).
* **Project folder**: click the project folder control, next to the environment selector, to choose the folder Claude works in.
  * **Cloud session**: select [repositories](#run-long-running-tasks-in-the-cloud) instead of a folder
  * **[Saved local or SSH environment](#create-a-saved-environment)**: the environment already has its folders. To change the folders, [edit the environment](#use-edit-or-remove-a-saved-environment).
* **Permission mode**: use the [mode selector](#choose-a-permission-mode) in the row, or the **Permission mode** option in the prompt box's **+** menu, to choose how much autonomy Claude has. You can change the permission mode during the session.
* **Model**: pick a [model](/docs/en/model-config#available-models) from the model picker toward the right end of the row. You can change the model during the session.

Type your task and press **Enter** to start.

### Start a session from a centered prompt box

If a new session shows the prompt box in the middle of the window, choose your folder and where Claude runs with the menus under the prompt box:

* **Project folder**: open the folder menu, the first control, then select a recent folder or the **Open a folder** option. Repositories for cloud sessions are in the **Repositories** submenu, and saved environments are in the **Environments** submenu.
* **Where Claude runs**: open the **Runs on** menu, the second control, then select **Local** or **Cloud**.
  * SSH connections and WSL distributions are in the **Other machines** submenu.
  * If you selected one folder and it's a local Git repository, the **Branch** option and **Worktree** switch are at the bottom of the **Runs on** menu.
* **Hidden Runs on menu**: to bring it back, open the folder menu and switch away from the environment you selected:
  * **On your computer or in the cloud**: select **Open a folder** and choose a folder
  * **On an SSH machine or WSL distribution**: select its name under **Environments > Other machines**

## Work with code

Give Claude the right context, control how much it does on its own, and review what it changed.

### Use the prompt box

Type what you want Claude to do and press **Enter** to send. Claude reads your project files, makes changes, and runs commands based on your [permission mode](#choose-a-permission-mode). You can redirect Claude at any point: click the stop button to interrupt immediately, or type a correction and press **Enter** to send it without stopping the running action. Claude reads the correction as soon as the current action completes and adjusts before its next step.

Click the **+** button next to the prompt box for file attachments, [skills](#use-skills), [connectors](#connect-external-tools), and [plugins](#install-plugins).

### Talk to Claude in a voice call

To start a voice call, click the **Talk to Claude** button if you see it in the prompt box. Claude answers out loud and passes your requests to the session. Answer permission prompts and plan approvals on screen. To hang up, click **End call**.

The **Talk to Claude** button has this icon:

![Talk to Claude icon: five vertical bars, tallest in the middle](https://mintcdn.com/claude-code/4KnY2PXVwLx7T7zv/images/voice-call-icon.svg?fit=max\&auto=format\&n=4KnY2PXVwLx7T7zv\&q=85\&s=43f4ee93a8165ece34f8b98e1d32860c)

Voice calls are in public beta on Pro, Max, Ultra, and Team plans. If you see the same button in a cloud session at [claude.ai/code](https://claude.ai/code), it starts a call there too.

### Accept a suggested prompt

After Claude replies, the Code tab can show a suggested next prompt as gray text in the empty prompt box. Claude Code [generates each suggestion](/docs/en/interactive-mode#prompt-suggestions) from your conversation with a short background request that counts toward your plan's usage limits or your API costs.

* **Use the suggestion**: press **Tab** or **Right arrow** to place it in the prompt box, edit it if you want, then press **Enter** to send it. Pressing **Enter** before you accept the suggestion doesn't send it.
* **Write your own prompt**: start typing. The suggestion shows only while the prompt box is empty and has no attached files.

To stop suggestions in local, SSH, and WSL sessions, turn off the **Prompt suggestions** toggle in **Settings > Code** or **Settings > Claude Code**. Each session stops showing them the next time it starts.

### Add files and context to prompts

To give Claude a file, @mention it or attach it in the prompt box:

* **@mention files**: type `@` followed by a filename to add a file to the conversation context.
  * **In a cloud session**: `@` can list files only after you send your first message. If `@` lists none, send your first message without the file, then @mention the file in your next message.
* **Attach files**: attach images, PDFs, and other files to your prompt from the **+** button next to the prompt box, or drag and drop files directly into the prompt. This is useful for sharing screenshots of bugs, design mockups, or reference documents.
  * **In a [WSL session](/docs/en/desktop-wsl)**: if the **+** menu shows **Add image** instead of **Add files or photos**, you can attach only images. To give Claude any other file from the session's folder, @mention it.

### Choose a permission mode

Permission modes control whether Claude asks before editing files, running commands, or both. To approve changes yourself, switch to Manual.

You can switch permission modes from whichever of these controls you see:

* The mode selector in the row under the prompt box
* The **Permission mode** option in the prompt box's **+** menu

To set a default permission mode for new local sessions, add `permissions.defaultMode` to your [settings file](/docs/en/settings#where-settings-live).

A mode you pick in a local session is remembered per folder and outranks a `defaultMode` in the project's `.claude/` settings. A new local session can still start in a `defaultMode` from `~/.claude/settings.json` or managed settings, so check the permission mode before your first message. If you pick Plan, it applies to this session only.

| Mode | Settings key | Behavior |
| - | - | - |
| **Manual** | `default` | Claude asks before editing files or running commands. You see a diff and can accept or reject each change. |
| **Accept edits** | `acceptEdits` | Claude auto-accepts file edits and common filesystem commands like `mkdir`, `touch`, and `mv`, but outside a cloud session still asks before running other terminal commands that aren't read-only. Use this when you trust file changes and want faster iteration. |
| **Plan** | `plan` | Claude reads files and runs commands to explore, then proposes a plan before starting the work. Good for complex tasks where you want to review the approach first. |
| **Auto** | `auto` | Claude runs without routine permission prompts; before actions such as most shell commands and network requests run, a background classifier checks that they align with your request. If the **Auto** option is grayed out or missing in the mode selector, see [Auto mode availability](#auto-mode-availability). |
| **Bypass permissions** | `bypassPermissions` | Claude skips most permission prompts. Checks can still stop [actions no mode auto-approves](/docs/en/permission-modes#actions-no-mode-auto-approves) and desktop actions such as deleting a session, though [archiving one](#work-across-sessions) runs. Equivalent to `--dangerously-skip-permissions`. On Pro, Max, and Ultra plans, enable "Allow bypass permissions mode" in **Settings > Code** or **Settings > Claude Code**. On Team and Enterprise plans, organization policy controls it. Only use this in sandboxed containers or VMs. |

The mode selector lists [`dontAsk` mode](/docs/en/permission-modes#allow-only-pre-approved-tools-with-dontask-mode) for a new local, SSH, or WSL session when you set the `permissions.defaultMode` key to `dontAsk` in one of these places:

* [Server-managed settings](/docs/en/server-managed-settings)
* [Your computer's managed settings](/docs/en/managed-settings#where-each-mechanism-stores-the-policy). On Windows, [keep WSL sessions on](/docs/en/admin-setup#wsl-sessions-in-claude-code-desktop) before you add a managed settings file
* `~/.claude/settings.json`, for a local session

`dontAsk` requires Claude Desktop v18.57950.0 or later in a WSL session, and v5.11492.0 or later with a [third-party provider](/docs/en/third-party-integrations).

> [!TIP]
>
> Start complex tasks in Plan so Claude maps out an approach before making changes. Once you approve the plan, switch to Accept edits or Manual to execute it. See [plan mode](/docs/en/permission-modes#analyze-before-you-edit-with-plan-mode) for more on this workflow.

Cloud sessions support Accept edits, Plan, and Auto. In Accept edits mode, Claude can run most shell commands and make most file edits in most cloud sessions without asking. Bypass permissions isn't available in cloud sessions, including sessions in a [self-hosted environment](/docs/en/self-hosted-environments).

Enterprise admins can restrict which permission modes are available. See [enterprise configuration](#enterprise-configuration) for details.

#### Auto mode availability

Auto mode is available to all users on the Anthropic API and requires Claude Opus 4.6 or later, Sonnet 4.6 or later, Haiku 5.5, or a [Fable model](/docs/en/model-config#work-with-fable). Organization administrators can turn auto mode off with the `disableAutoMode` key in [managed settings](#managed-settings).

With a [third-party provider](/docs/en/third-party-integrations) such as Amazon Bedrock, Microsoft Foundry, or Google Cloud's Agent Platform, formerly Vertex AI, auto mode is available for the same models. On those providers, Opus 4.6 and Sonnet 4.6 also require Claude Desktop v6.28899.2 or later. If the **Auto** option is grayed out with `Not available for the selected model` while Opus 4.6 or Sonnet 4.6 is selected, [check your version](#check-your-version) and update Desktop.

### Preview your app

Claude can start a dev server and open it in the Browser pane to verify its changes. This works for frontend web apps as well as backend servers: Claude can test API endpoints, view server logs, and iterate on issues it finds. You can ask Claude to preview at any time.

In a local session, click a link to an HTML, PDF, or video file in Claude's reply to open it in the Browser pane. In an SSH or WSL session, you can [preview an HTML file](#preview-html-files-in-ssh-and-wsl-sessions).

> [!NOTE]
>
> In an [SSH session](#ssh-sessions), Claude doesn't have the Browser pane's tools, so it can't open your app in the pane or [auto-verify](#auto-verify-changes) its changes. The pane's **Dev servers** menu and your [configured preview servers](#configure-preview-servers) aren't available either. To look at the app yourself, start its server on the remote machine, then [forward its port to your computer](/docs/en/desktop-ssh-troubleshooting#reach-a-port-on-the-remote-machine).

If the Browser pane isn't open after Claude starts a server in a local session, click **Open** on the server's card in the chat.

From the Browser pane, you can:

* Interact with your running app directly in the Browser pane
* Watch Claude verify its own changes: it takes screenshots, inspects the DOM, clicks elements, fills forms, and fixes issues it finds
* Start or stop servers, or stop them all at once, from the **Dev servers** menu in the Browser pane's header
* Choose whether the Browser keeps cookies after you quit Desktop with **Keep cookies** in the Browser pane's **⋯** menu. In an SSH session, you lose them whichever option you choose.

Claude creates the initial server configuration based on your project. If your app uses a custom dev command, edit `.claude/launch.json` to match your setup. See [Configure preview servers](#configure-preview-servers) for the full reference.

To clear the Browser's saved data, select **Clear browsing data** in the Browser pane's **⋯** menu. To turn **Let Claude use the built-in browser** on or off, go to **Settings > Code** or **Settings > Claude Code**.

#### Preview HTML files in SSH and WSL sessions

In an [SSH](#ssh-sessions) or [WSL](/docs/en/desktop-wsl) session, click a link to an HTML file in Claude's reply to preview the file in the Browser pane. If charts or tables in the preview stay empty, the notice above it tells you why:

* **The notice says that scripts don't run**: before Claude Desktop v4.23118.0, these previews didn't run scripts, so update Desktop and open the file again. If Desktop is up to date and the notice stays, restart Desktop. If it still stays, scripts may be [off for your organization](#turn-off-scripts-in-ssh-and-wsl-previews-for-your-organization), so ask your administrator.
* **The notice says nothing about scripts**: for example, `Parts may be missing here`. Scripts written in the file run, but a chart that loads its library from the web stays empty. If the notice has an **Export** button, select it and open the saved file in your browser, where content from the web loads.

If you closed the notice, open the file again to bring it back.

#### Turn off scripts in SSH and WSL previews for your organization

To keep [HTML previews in SSH and WSL sessions](#preview-html-files-in-ssh-and-wsl-sessions) from running scripts in the Browser pane and the [**Files** pane](#open-and-edit-files), set the [`disableRemotePreviewScripts` managed setting](#managed-settings) to `true`. Users can still browse external sites. Requires Claude Desktop v5.1231.0 or later for the Browser pane, and v7.37095.0 or later for the file pane.

> [!NOTE]
>
> To stop scripts in the Browser pane's HTML previews on versions before v5.1231.0, update Desktop, or also set `disableBrowserExternalNavigation` to `true`. Users then [can't browse external sites](#restrict-external-browsing-for-your-organization) on any computer that receives `disableBrowserExternalNavigation`. Before you set `disableBrowserExternalNavigation`, check [how it affects Cowork and chat](#external-browsing-settings-also-apply-to-cowork-and-chat). For the file pane, both keys require v7.37095.0 or later, so update Desktop.

Set each key in your [server-managed settings](/docs/en/server-managed-settings), or in a [Claude Code MDM policy or managed settings file](/docs/en/managed-settings#where-each-mechanism-stores-the-policy) on the computer that runs Desktop. Desktop doesn't read these keys from the remote machine, the WSL distribution, a [`policyHelper`](/docs/en/settings-reference#policyhelper), or [Desktop's own policies](#device-management-policies). With a [third-party provider](/docs/en/third-party-integrations), use the MDM policy or the file.

> [!WARNING]
>
> If the computer that runs Desktop receives no Claude Code managed settings yet, also set [`parentSettingsBehavior`](/docs/en/settings-reference#parentsettingsbehavior) to `"merge"` in the managed settings that you create. Desktop passes its own policy to Claude Code, and without `"merge"`, Claude Code [ignores that policy](/docs/en/managed-settings#let-an-embedding-host-add-policy) once the computer has managed settings. On Windows, if you create a managed settings file, users also lose WSL sessions until you [allow them](/docs/en/admin-setup#wsl-sessions-in-claude-code-desktop).
>
> If the computer already receives Claude Code managed settings, add the setting to those, and leave `parentSettingsBehavior` as it is there. On a computer with more than one MDM policy or managed settings file, use the [highest-ranked one](/docs/en/managed-settings#how-claude-code-combines-managed-sources).

Then have users restart Desktop to make sure that the setting applies, and tell them what to expect:

* **SSH and WSL files they open in the Browser pane**: the preview doesn't run scripts, so charts and tables that scripts draw stay empty
* **Browser pane previews that are running scripts**: if Desktop picks up the setting before the restart, they close. Users see a message that starts `This preview closed because scripts are turned off for previews.`
* **SSH and WSL files they open in the file pane**: an HTML file shows as code in place of its preview. Users see `HTML preview isn’t available here, so this file is shown as code.`
* **Files they export**: if a user [exports a file](#preview-html-files-in-ssh-and-wsl-sessions) and opens it in a browser, its scripts run there, with or without this setting

##### Check a computer for scripts that still run

After the restart, [open any HTML file](#preview-html-files-in-ssh-and-wsl-sessions) from an SSH or WSL session on that computer, in the Browser pane. If the notice above the preview says nothing about scripts, scripts still run there. Check [Desktop's version](#check-your-version), where you put the key, and that its value is the JSON Boolean `true`.

Then [select **Files**](#arrange-your-workspace) and open the same file from the file tree. With scripts off, after a few seconds the pane offers no **Preview** (an eye icon) for the file. If the pane shows the page or still offers **Preview**, scripts still run there. Make the same checks; for the file pane, [Desktop's version](#check-your-version) must be v7.37095.0 or later.

### Browse external sites

The Browser pane is a tabbed browser, so you can open documentation, issue trackers, or any other site next to your running app. To open the Browser, press **Cmd+Shift+B** on macOS or **Ctrl+Shift+B** on Windows, or [select **Browser**](#arrange-your-workspace). You can sign in to sites in the pane, including popup sign-in flows such as Google OAuth.

The first time you click an external link in the chat, a dialog asks whether links open in the Browser pane or in your default browser. To change your choice later, use **Open links in built-in browser** in the Browser pane's **⋯** menu. If it isn't there, open **More settings** in that menu. **Cmd**-click on macOS or **Ctrl**-click on Windows opens a link in your default browser directly.

Claude can read and interact with external pages using the same tools it uses to [verify your app](#preview-your-app), with two additional safety checks:

* When [auto mode is available](#auto-mode-availability) for the session, its safety classifiers review Claude's write actions on external pages, such as typing. The review applies in every permission mode, though Claude Code v2.1.345 or later [can skip it in Bypass permissions mode](/docs/en/permission-modes#skip-all-checks-with-bypasspermissions-mode). A flagged action is blocked, or needs your approval after [repeated blocks](/docs/en/permission-modes#when-auto-mode-falls-back).
* A permission card can ask you to approve a new site before Claude uses it.

#### Approve Claude's actions on a site

Outside Auto and Bypass permissions modes, a permission card appears before Claude uses an external site you haven't approved. Choose the **Deny** option or an allow option. You see up to two of these on a card:

* **Allow once**: approves the page Claude is on or opening in a Browser pane tab, until the tab reloads or loads another page
* **Allow for this session**: approves that site in this session for up to 24 hours, ending sooner if you quit the app or archive the session
* **Always allow**: saves the approval for that site on your device, and you can revoke it in Settings

Each site needs its own approval. Your local dev servers and project files don't need approval.

On financial, high-risk, and internal company sites, Claude might ask for your approval even in Auto and Bypass permissions modes, sometimes for each action.

Even on an approved site, Claude won't purchase items, create accounts, or bypass CAPTCHAs without your input. Browsing in the Browser pane uses the same safety model as the [Claude in Chrome extension](/docs/en/chrome). See [Using Claude in Chrome safely](https://support.claude.com/en/articles/12902428-using-claude-in-chrome-safely) for how Claude handles sensitive sites and risky actions.

#### Choose between the Browser and the Chrome extension

The Browser pane uses a browser profile separate from your personal browser. Use it for building and testing your app and for sites that don't need your identity. When you want Claude to act as you in your logged-in sessions, use the [Claude in Chrome extension](/docs/en/chrome) instead, which shares your browser's login state.

#### Restrict external browsing for your organization

The Browser follows the same [site allowlist and blocklist controls](https://support.claude.com/en/articles/13065128-claude-in-chrome-admin-controls) as the Claude in Chrome extension. If your organization already configured those lists for the extension, the Browser respects them automatically. Administrators can also turn off Claude's tools on external pages with the [`browserExternalPageTools` managed setting](#managed-settings). With tools disabled, users can still visit external sites; Claude's tools can't read or act on them.

To turn off external browsing entirely, set the [`disableBrowserExternalNavigation` managed setting](#managed-settings) to `true`. This blocks all external navigation in the Browser, including sites on your organization's allowlist. Localhost dev servers and file previews keep working, but [HTML previews in SSH and WSL sessions](#turn-off-scripts-in-ssh-and-wsl-previews-for-your-organization) don't run scripts. Use `browserExternalPageTools` to let users keep browsing external sites without Claude's tools, and `disableBrowserExternalNavigation` to block external sites for both users and Claude.

#### External browsing settings also apply to Cowork and chat

If you set `browserExternalPageTools` or `disableBrowserExternalNavigation`, you also restrict the built-in browser in the Desktop app's [Cowork](https://claude.com/docs/cowork/overview) and chat, because it's the same browser as the Code tab's Browser pane.

Each setting restricts more in Cowork and chat than in the Code tab:

* **`browserExternalPageTools` set to `"disabled"`**: Claude's tools can't open, read, or act on pages in the built-in browser, including localhost pages. Users can still browse in it themselves.
* **`disableBrowserExternalNavigation` set to `true`**: the built-in browser is off for users and Claude, including for localhost pages

The [Claude in Chrome extension](/docs/en/chrome) stays on when you set either key. To restrict the extension, use the [Claude in Chrome admin controls](https://support.claude.com/en/articles/13065128-claude-in-chrome-admin-controls).

### Review changes with diff view

After Claude makes changes to your code, the diff view lets you review modifications file by file before creating a pull request. To open the diff view, click the line counts, such as `+12 -1`, in the **Changes** card of the [session details panel](#see-session-details), or [select **Changes**](#arrange-your-workspace). A cloud session's diff against the base branch can [leave out changes that aren't pushed yet](/docs/en/claude-code-on-the-web#troubleshoot-a-missing-file-in-the-diff-view).

To comment on specific lines, hover over a line and click the **+** that appears beside its line number to open a comment box. Type your feedback and press **Enter** to add the comment. After adding comments to multiple lines, submit all comments at once:

* **macOS**: press **Cmd+Enter**
* **Windows**: press **Ctrl+Enter**

Claude reads your comments and makes the requested changes, which appear as a new diff you can review.

### Review your code

To have Claude review your changes before you commit, enter `/code-review` in the [prompt box](#use-the-prompt-box). The findings arrive in the conversation when the review completes.

In local, [SSH](#ssh-sessions), and [WSL](/docs/en/desktop-wsl) sessions, the findings appear as a **Code review** card, grouped by file. Use the card to act on them:

* Click **Walk through in changes** to open the diff view and step through the findings one at a time. A finding in the current diff appears at its line, where you can click **Fix this one** or dismiss it.
* Click **Apply fixes** to ask Claude to fix the findings that are still open.

In any session, you can also ask Claude in the prompt box to fix what the review found. For what `/code-review` looks for and the arguments it takes, see [Review locally with `/code-review`](/docs/en/code-review-local).

### Monitor pull request status

To have Claude fix failing checks, or to have GitHub merge the pull request, turn on **Auto-fix** or **Merge when ready**. After you open a pull request, it appears in the **Changes** card of the [session details panel](#see-session-details) with the status of its CI checks. Open the **⋯** menu beside its title:

* **Auto-fix**: in a local, SSH, or WSL session, Claude also addresses new review comments that someone other than you leaves. The comment's author has to have push access to the repository or be a GitHub App.
* **Merge when ready**: turns on GitHub's auto-merge for the PR. In a local, SSH, or WSL session, Desktop requests a squash merge unless the repository disallows squash merging or the base branch uses a merge queue.
  * **In SSH and WSL sessions**: you can turn on **Merge when ready** for pull requests on github.com that list your account as the author. For any other pull request, turn on auto-merge on GitHub.
  * **If the repository doesn't allow auto-merge**: **Merge when ready** doesn't turn on, so enable auto-merge in your [GitHub repository settings](https://docs.github.com/en/repositories/configuring-branches-and-merges-in-your-repository/configuring-pull-request-merges/managing-auto-merge-for-pull-requests-in-your-repository) first
* **[Earlier layout](#check-which-layout-you-have)**: once the session has a pull request, click **CI** on its status bar.

To archive the session automatically once the PR merges or closes, turn on [auto-archive](#archive-a-session) in **Settings > Code** or **Settings > Claude Code**.

> [!NOTE]
>
> PR monitoring requires the [GitHub CLI (`gh`)](https://cli.github.com/) to be installed and authenticated on your machine.
>
> In an [SSH session](#ssh-sessions), set up `git` and `gh` on the remote machine before you click **Create PR**, because Claude pushes the branch and runs `gh pr create` there. Then check there that `git push` works and that `gh auth status` reports that you are logged in.

## Arrange your workspace

The Code tab is built around panes you can arrange in any layout: chat, diff, browser, terminal, file, plan, tasks, and subagent, along with the [iOS Simulator](/docs/en/desktop-ios-simulator) on macOS. Drag a pane by its tab or the handle at its top to reposition it, or drag a pane edge to resize it. Press **Cmd+\\** on macOS or **Ctrl+\\** on Windows to close the focused pane.

To open another pane, hover over the icons at the top of the session to see each button's name, such as **Terminal** or **Show side panel**. Then follow the steps for the buttons you have:

* **Show side panel** or **Hide side panel**: show the panel if it's hidden, then pick a pane from the panel's list or **+** menu.
* **Terminal**, **Changes** for the diff view, **Browser**, and **Files**: click the pane's button. If you don't see the button, select the pane from **View options** or **More > View options** in the **⋯** menu after the session title.

To open **Background tasks** or **Plan** once the session has something to show in it, select it from the side panel or from **View options** or **More > View options**.

To work across screens, pop a pane such as the diff or terminal out into its own window, and dock it back when you're done. Claude keeps working in the main window.

> [!NOTE]
>
> The pane layout, terminal, file editor, and view modes in this section require Claude Desktop v1.2581.0 or later. Open **Claude > Check for Updates…** on macOS or **Help > Check for Updates…** on Windows to update. For a Microsoft Store install, update in the Store.

### See session details

The session details panel is a set of cards beside the chat that show where the session runs, what it changed, and what it's running. The panel appears after you start a session, while the chat is wide enough for it.

#### View or edit instructions and memory

In a local session, if the panel's **Environment** card shows **Instructions** and **Memory**, you can view and edit the folder's [`CLAUDE.md`](/docs/en/memory#claude-md-files) and the [auto memory](/docs/en/memory#auto-memory) saved on your computer:

* **Requirements**: a Pro, Max, Ultra, Team, or Enterprise plan and Claude Desktop [v18.19841.0 or later](#check-your-version)
* **Open them**: click **Instructions** or **Memory**, or open [**Edit environment**](#use-edit-or-remove-a-saved-environment) for a saved local environment
* **Start from a draft**: if **Instructions** is empty, click **Draft for me** to have Claude suggest instructions from the folder's files

In an SSH or WSL session, if the **Environment** card shows **Instructions** and **Memory**, you can view both. If either is view-only, ask Claude to change it.

#### Hide or show the session details panel

To hide or show the panel, click **Hide session rail** or **Show session rail** in the session's title bar, or under **View options** in the bar's **⋯** menu. If the title bar shows an **Activity panel** button instead, click it. If you still don't see the panel, [check which Code tab layout you have](#check-which-layout-you-have).

If the panel disappears when a mod's [backdrop](/docs/en/plugins/mods/interface#put-a-backdrop-behind-the-conversation) shows, click **Show session rail** or **Activity panel** to bring it back.

### Minimize a pane

To keep the Terminal, Browser, [iOS Simulator](/docs/en/desktop-ios-simulator), or a [side chat](#ask-a-side-question-without-derailing-the-session) in view at a small size, click **Minimize** in the pane's header. The button requires Claude Desktop v4.0.0 or later. With a [third-party provider](/docs/en/third-party-integrations) it requires v5.11492.0 or later, so [check your version](#check-your-version). In a cloud session, the Browser pane doesn't have the button.

The minimized pane appears in the [session details panel](#see-session-details) or floats in a corner of the chat:

* **In the panel**: the minimized pane sits below the panel's cards, where you can't move or resize it. To float it over the chat instead, [hide the panel](#hide-or-show-the-session-details-panel).
* **In a corner of the chat**: hover over the minimized pane to show its header. Drag the header to move it to another corner. To resize it, drag the corner of the minimized pane nearest the center of the chat.

To get the full pane back, click **Expand** in the minimized pane's header. To close the minimized pane instead, click the close button beside **Expand**.

### Run commands in the terminal

The integrated terminal lets you run commands alongside your session without switching to another app. To open it, [select **Terminal**](#arrange-your-workspace) or press **Ctrl+\`** on macOS or Windows. The terminal opens in your session's working directory, so commands like `npm test` or `git status` see the same files that Claude is editing.

To open a second terminal tab, click **+** above the terminal, then select **Terminal** if a menu opens.

The terminal is available in local and [SSH](#ssh-sessions) sessions, but it can be unavailable in these cases:

* **Some WSL sessions**: see [If the terminal or connectors are unavailable](/docs/en/desktop-wsl#check-for-the-terminal-and-connectors)
* **Some SSH sessions on a Windows remote machine**: ask Claude to run your commands, or use `ssh` in your own terminal

### Open and edit files

To open a file Claude mentions, click its path in the chat.

To edit a file yourself, use the [file pane](#arrange-your-workspace):

* **Local sessions**: you can edit files inside the session's working directory, except some view-only ones such as `.mcp.json` and `.claude/settings.json`. To change one, [open it in another app](#open-files-in-other-apps).
* **SSH sessions on a Linux machine, and WSL sessions**: you can edit most text files too. Requires Claude Desktop v19.28495.1 or later.
* **If the file pane is view-only**: ask Claude to edit the file. View-only cases include cloud sessions, SSH sessions on a macOS or Windows machine, and SSH or WSL sessions with a [third-party provider](/docs/en/third-party-integrations).

#### Save edits in the file pane

By default, your edits in the file pane save on their own, so the pane shows no **Save** button. To save your edits yourself, uncheck **Auto save** in the pane's **⋯** menu. With **Auto save** off, click **Save** after you change a file to write your edits, or **Cancel** to revert them.

If the pane warns that the file changed on disk, choose in the warning whether to save your edits over that version or discard them.

### Open files in other apps

Right-click any file path in the chat, diff viewer, or file pane to open a context menu:

* **Attach as context**: add the file to your next prompt
* **Open in**: open the file in an installed editor such as VS Code, Cursor, or Zed
* **Show in Finder** on macOS, **Show in Explorer** on Windows: open the containing folder
* **Copy**: a submenu that copies the file's **Absolute path**, **Relative path**, or **Filename**

### Switch view modes

View modes control how much detail appears in the chat transcript. To switch view modes, open the **⋯** menu after the session title, select **Transcript view**, and pick a mode. If the menu shows **View options** instead, select it and pick a mode under **Transcript view**.

To cycle through the modes, press **Ctrl+O** on macOS or Windows. The Thinking mode appears in the menu only after Claude has produced thinking in the session you're viewing.

| Mode | What it shows |
| - | - |
| **Normal** | Tool calls collapsed into summaries, with full text responses |
| **Thinking** | Tool calls collapsed into summaries, plus Claude's thinking |
| **Verbose** | Every tool call, file read, and intermediate step Claude takes, plus Claude's thinking |

Use Thinking to follow Claude's reasoning with tool calls still collapsed. Use Verbose when debugging why Claude took a particular action. Claude Desktop versions before 1.46388.1 also list a Summary mode, and a session still set to Summary opens in Normal once you update.

### Keyboard shortcuts

Press **Cmd+/** on macOS or **Ctrl+/** on Windows to see all shortcuts available in the Code tab. The table in this section shows the macOS keys. On Windows and Linux, change these keys:

* **Cmd+Option**: press **Alt**
* **Cmd+Ctrl**: press **Ctrl+Alt**
* **Cmd**: press **Ctrl**

Shortcuts that start with `Ctrl` stay the same on every platform.

| Shortcut | Action |
| - | - |
| `Cmd` `/` | Show keyboard shortcuts |
| `Cmd` `N` | New session |
| `Cmd` `Option` `1`–`9` | On the new session screen in the [current layout](#check-which-layout-you-have), select an environment |
| `Cmd` `Option` `0` | On the new session screen in the current layout, open the [**New environment** dialog](#create-a-saved-environment) |
| `Cmd` `W` | Close session |
| `Ctrl` `Tab` / `Ctrl` `Shift` `Tab` | Switch between sessions |
| `Cmd` `Shift` `]` / `Cmd` `Shift` `[` | Next or previous session |
| `Esc` | Stop Claude's response |
| `Tab` / `Right arrow` | [Accept the suggested prompt](#accept-a-suggested-prompt) in an empty prompt box |
| `Cmd` `Shift` `D` | Toggle diff pane |
| `Cmd` `Shift` `B` | Toggle Browser pane |
| `Cmd` `Shift` `S` | Select an element in the Browser |
| `Ctrl` `` ` `` | Toggle terminal pane |
| `Cmd` `\` | Close focused pane |
| `Cmd` `Ctrl` `W` | Take focused session out of [split view](#work-in-parallel-with-sessions) |
| `Cmd` `;` | Open side chat |
| `Ctrl` `O` | Cycle view modes |
| `Cmd` `Shift` `M` | Open permission mode menu |
| `Cmd` `Shift` `I` | Open model menu |
| `Cmd` `Shift` `E` | Open effort menu |
| `1`–`9` | Select item in an open menu |

These shortcuts apply to the Code tab. In Desktop, `Shift+Tab` doesn't cycle permission modes as it does in the terminal's [interactive mode](/docs/en/interactive-mode#keyboard-shortcuts).

### Check usage

You can see how full this session's context window is in either Code tab layout:

* **Current layout**: click the context meter under the prompt box to see what is using the window by category. If the [session details panel](#see-session-details) has a **Context** card, open the card instead.
* **[Earlier layout](#check-which-layout-you-have)**: click the usage ring next to the model picker. Its popover shows your context window usage.

In either layout, type `/context` in the prompt box to print a per-category breakdown of this session's context window in the chat.

Click the usage ring to see your plan usage, which is shared across all your Claude Code surfaces. The ring is under the prompt box or next to your name at the bottom of the sidebar.

## Let Claude use your computer

Computer use lets Claude open your apps, control your screen, and work directly on your machine the way you would. Ask Claude to interact with a desktop tool that has no CLI, or automate something that only works through a GUI. For running and testing iOS apps, Desktop opens the dedicated [iOS Simulator pane](/docs/en/desktop-ios-simulator) instead of controlling your screen; the pane works without enabling computer use.

> [!NOTE]
>
> Computer use in the Code tab is available on macOS and Windows for Pro, Max, and Ultra plans. Computer use is in public beta for Team and Enterprise plans. The Claude Desktop app must be running. On macOS, computer use requires macOS 14 or later.
>
> On Team and Enterprise, you need Claude Desktop [v18.33141.0 or later](#check-your-version), and an [Owner](/docs/en/server-managed-settings#access-control) must turn on computer use in [**Organization settings > Capabilities**](https://claude.ai/admin-settings/capabilities). [Some organizations can't turn on computer use](https://support.claude.com/en/articles/18483812-set-up-computer-use-for-team-and-enterprise-plans#h_4a9b58b109).

Check that computer use is [on in Settings](#enable-computer-use) before you ask Claude to control your screen. On macOS, you also need to grant Accessibility and Screen Recording permissions.

On macOS 15 or later, and on Windows with a Pro, Max, or Ultra plan, computer use can also run in the background in approved apps while you keep working.

> [!WARNING]
>
> Unlike the [sandboxed Bash tool](/docs/en/sandboxing), computer use runs on your actual desktop with access to whatever you approve. Claude checks each action and flags potential prompt injection from on-screen content, but the trust boundary is different. See the [computer use safety guide](https://support.claude.com/en/articles/14128542) for best practices.

### When computer use applies

Claude has several ways to interact with an app or service, and computer use is the broadest and slowest. It tries the most precise tool first:

* If you have a [connector](#connect-external-tools) for a service, Claude uses the connector.
* If the task is a shell command, Claude uses Bash.
* If the task is browser work and the [Browser pane](#browse-external-sites) or [Claude in Chrome](/docs/en/chrome) is available, Claude uses one of those browsers.
* If the task is running or testing an iOS app, Claude uses the [iOS Simulator pane](/docs/en/desktop-ios-simulator), which doesn't use screen control.
* If none of those apply, Claude uses computer use.

The [per-app access tiers](#app-permissions) reinforce this: browsers are capped at view-only, and terminals and IDEs at click-only, steering Claude toward the dedicated tool even when computer use is active. Screen control is reserved for things nothing else can reach, like native apps, hardware control panels, or proprietary tools without an API.

### Enable computer use

**1. Update the desktop app**

On macOS and Windows, download or update Claude Desktop at [claude.com/download](https://claude.com/download). Then restart the app.

On Team or Enterprise, if [your version](#check-your-version) is still below v18.33141.0, check for updates again later. If a [device policy](#device-management-policies) turns off auto-updates, ask your administrator for v18.33141.0 or later.

**2. Turn on computer use**

In the desktop app, open **Settings > Capabilities**. Under **Computer use**, turn on the **Enable computer use** toggle if it's off:

* **Windows**: setup is complete
* **macOS**: continue to the next step

**3. Grant macOS permissions**

On macOS, grant two system permissions before the toggle takes effect:

* **Accessibility**: lets Claude click, type, and scroll
* **Screen Recording**: lets Claude see what's on your screen

Click the **Open System Settings** button next to each permission you haven't granted, then allow it.

To allow Accessibility on macOS 27.3 or later, add Claude in System Settings:

1. Open **System Settings > Privacy & Security > System & App Protection Override**.
2. If Claude is already listed, remove it so you can choose its access when you add it.
3. Click **+** and add Claude.
4. Click **Override System Protections**, which lets the Claude app control your whole Mac. If you click **Choose Apps** instead, Claude can't click or type reliably.

If the **Enable computer use** toggle is missing or grayed out, check that you meet the [plan and platform requirements](#let-claude-use-your-computer), then update and restart the app. If you have a custom role on Enterprise, ask an Owner to give that role access to computer use.

### App permissions

The first time Claude needs to use an app, a prompt appears in your session. Click **Allow for this session** or **Deny**.

The prompt also shows what level of control Claude gets for that app. These tiers are fixed by app category and can't be changed:

| Tier | What Claude can do | Applies to |
| :- | :- | :- |
| View only | See the app in screenshots | Browsers, trading platforms |
| Click only | Click and scroll, but not type or use keyboard shortcuts | Terminals, IDEs |
| Full access | Click, type, drag, and use keyboard shortcuts | Most other apps |

Apps with broad reach, like terminals, Finder or File Explorer, and System Settings or Settings, show an extra warning in the prompt so you know what approving them grants.

In Settings, the **Computer use** section where you [turn computer use on](#enable-computer-use) includes these options:

* **Denied apps**: add apps here to reject them without prompting. Claude may still affect a denied app indirectly through actions in an allowed app, but it can't interact with the denied app directly.
* **Unhide apps when Claude finishes**: when computer use isn't running in the background, Claude hides your other windows while it works so it interacts with only the approved app. When Claude finishes, hidden windows are restored unless you turn this setting off.

## Manage sessions

Each session is an independent conversation with its own context. You can run multiple sessions in parallel, branch off [side chats](#ask-a-side-question-without-derailing-the-session), let Claude check on and message your other sessions, or send work to the cloud.

### Work in parallel with sessions

Click **+ New** or **New session** in the sidebar, or press **Cmd+N** on macOS or **Ctrl+N** on Windows, to work on multiple tasks in parallel. Press **Ctrl+Tab** and **Ctrl+Shift+Tab** to switch between sessions.

You can also open a second session next to the current session or in a window of its own:

* **Side by side**: hold **Option** on macOS or **Alt** on Windows and click a session in the sidebar, or right-click the session and select **Open in**, then **Split view**
* **In its own window**: hold **Cmd** on macOS or **Ctrl** on Windows and click a session, or right-click the session and select **Open in**, then **New window**

In the split view, the pane you opened or clicked last has focus, and the other pane is dimmed. To change which session a pane shows, click in that pane to give it focus, then click a session in the sidebar. To take the focused session out of the split view, press **Cmd+Ctrl+W** on macOS or **Ctrl+Alt+W** on Windows.

#### Ask Claude to open another session

From a local session, ask Claude to show another local or SSH session in split view. For example, type "Open auth-fix in split view." Requires Claude Desktop v8.23656.0 or later.

You see an approval card first, except for sessions started from this one or when this session is in certain [permission modes](#choose-a-permission-mode):

* **Sessions started from this one**, such as [suggested tasks](#start-a-task-that-claude-suggests): usually no card appears, unless this session is in Plan.
* **Other sessions**: when this session is in Auto or Bypass permissions, Claude usually opens the session without a card. You still see a card in some cases, such as Auto with the other session in Bypass permissions.

Work that resumes when you open a session yourself also resumes when Claude opens it, in that session's permission mode. One example is a turn interrupted by quitting Desktop.

To stop Claude in local sessions from opening sessions on screen, add this [deny rule](/docs/en/permissions#manage-permissions) to `~/.claude/settings.json` or your organization's [managed settings](#managed-settings):

```json theme={null}
{
  "permissions": {
    "deny": ["mcp__ccd_window__open_session_in"]
  }
}
```

If your organization sets [`allowManagedPermissionRulesOnly`](/docs/en/settings-reference#allowmanagedpermissionrulesonly), ask your administrator to add the rule to managed settings.

#### Run a session in its own worktree

In a project that's a Git repository, turn on **Worktree** before you start a session to run it in its own [Git worktree](/docs/en/worktrees), an isolated copy of the project. By default, **Worktree** is off and Claude works in the project folder itself.

On the [current layout](#check-which-layout-you-have), look for **Worktree** in the [row under the prompt box](#start-a-session). In these cases, you set it somewhere else:

* **With the [prompt box in the middle of the window](#start-a-session-from-a-centered-prompt-box)**: open the **Runs on** menu and turn on **Worktree** at the bottom. If a saved local or SSH environment hides the menu, set **Worktree** as [that environment's default](#use-edit-or-remove-a-saved-environment).
  * **With several folders**: select **Branch** in the **Runs on** menu, select the folder to isolate, and turn on **Worktree** at the bottom of its branch list
* **With a [third-party provider](/docs/en/third-party-integrations) and the prompt box not in the middle**: if the row shows the project folder control but not **Worktree**, click the project folder control and turn on **Worktree**
* **As the default for a [saved local or SSH environment](#create-a-saved-environment)**: set **Worktree** when you create or edit the environment
* **[Earlier layout](#check-which-layout-you-have)**: select the **worktree** checkbox beside the branch name, above the prompt box

Worktrees are stored in `<project-root>/.claude/worktrees/` by default. To store them in a custom directory instead, change the setting for your session type:

* **Local sessions**: set **Worktree location** in **Settings > Code** or **Settings > Claude Code**
* **SSH sessions**: set **Worktree folder** on the [SSH connection](/docs/en/desktop-ssh#set-the-worktree-folder-on-an-existing-connection)

You can also set a **Branch prefix** in **Settings > Code** or **Settings > Claude Code**. Desktop prepends it to every worktree branch name, which is useful for keeping Claude-created branches organized.

To include gitignored files like `.env` in new worktrees, create a [`.worktreeinclude` file](/docs/en/worktrees#copy-gitignored-files-into-worktrees) in your project root. See [What worktrees share with the main checkout](/docs/en/worktrees#what-worktrees-share-with-the-main-checkout) for where a worktree session reads project settings, hooks, and skills.

> [!NOTE]
>
> Session isolation requires [Git](https://git-scm.com/downloads). Most Macs include Git by default. Run `git --version` in Terminal to check; if it prints a version number, Git is installed. If you run into Git errors, ask Claude in [Cowork](https://claude.com/product/cowork) to help troubleshoot your setup.

#### Where MCP servers start in a worktree session

If you turn on **Worktree**, stdio [MCP servers](/docs/en/mcp) from `.mcp.json`, `~/.claude.json`, and plugins start in the main checkout. Some of these sessions start them in the worktree instead, such as an SSH session opened on a subfolder of the repository. Each server's `CLAUDE_PROJECT_DIR` variable points at the folder it starts in.

To run the servers in a worktree, start the session from your terminal with [`claude --worktree`](/docs/en/worktrees#start-claude-in-a-worktree).

### Add or remove folders in a session

Add folders before the session starts or while it runs:

* **Before a local or SSH session starts**: add the folders under **Folders** when you [create a saved environment](#create-a-saved-environment) or edit one, then [start the session from that saved environment](#use-edit-or-remove-a-saved-environment).
* **While a local or [SSH](#ssh-sessions) session runs**: click **+** next to the prompt box and select **Add folder**. Claude works in that folder itself, with no [worktree](#run-a-session-in-its-own-worktree).

To remove an added folder from a session on Claude Desktop [v18.57950.1 or later](#check-your-version), right-click its name in the **Environment** card of the [session details panel](#see-session-details) and select **Remove folder**.

If you can't remove a folder, use the step for your case:

* **Removal fails because the folder is inside another added folder**: remove the outer folder, then the inner one.
* **Any other case, such as the [project folder](#start-a-session) or a cloud session's repository**: if the session's [saved environment](#use-edit-or-remove-a-saved-environment) lists the folder under **Folders**, remove it there. Then start a new session without the folder or any folder that contains it.

Claude can still reach a folder you removed or didn't add, for example through a parent folder in the session, the [`permissions.additionalDirectories`](/docs/en/settings-reference#permissions-additionaldirectories) setting, or [Auto or Bypass permissions mode](#choose-a-permission-mode).

### Archive a session

Before you archive a session that has a worktree, see [Keep uncommitted changes when a session is archived](#keep-uncommitted-changes-when-a-session-is-archived). To archive a session, hover over it in the sidebar, open its menu, and select **Archive**. The session moves to your [archived sessions](#organize-and-find-sessions).

To have sessions archive themselves, go to **Settings > Code** or **Settings > Claude Code** and turn on one or both of these settings:

* **Auto-archive sessions after PR merge or close**: archives a session when its pull request merges or closes
* **Archive inactive sessions**: archives a session, including an [SSH session](#ssh-sessions), after the number of days without activity that you choose

Cloud sessions don't archive themselves. Desktop usually waits while Claude is still working in a session. To keep these settings from archiving a session, open its menu in the sidebar and select **Pin**.

#### Keep uncommitted changes when a session is archived

You can lose work in a session's worktree when the session is archived, so save what you want to keep first:

* **If you need files that Git ignores, such as `.env`**: copy them to a folder outside the worktree before the session is archived. They don't count as changes, so Desktop can delete the worktree
* **If Desktop asks about uncommitted changes**: select **Archive anyway** to discard them, or cancel and commit them
* **If the only changes are untracked files**: commit the ones you want to keep before a pull request that Claude opened in the session merges, because Desktop can then delete them without asking
* **In any other case with uncommitted changes**: the worktree stays on disk with its changes. For a local session, Desktop removes both about 30 days after the session is archived or you last open it, whichever is later. To keep the changes, open the session from your [archived sessions](#organize-and-find-sessions) and select **Unarchive**

### Organize and find sessions

You group, sort, and find sessions from an icon in the sidebar's session list:

* **Current layout**: hover over a heading in the session list to show the **Group and sort** icon, then click it.
  * To find archived sessions, select **View all**, then open the **Archived** tab. If you don't see that tab, open the **Active** menu and select **Archived**.
* **[Earlier layout](#check-which-layout-you-have)**: the **Filter** icon shows without hovering. Click it to arrange the list with **Group by** or **Sort by**. To show archived sessions, select **Status**, then **Archived**.

To rename a session, open it and click the session title in the title bar.

### Check and free up context

To check context usage, see [Check usage](#check-usage). When context fills up, Claude automatically summarizes the conversation and continues working. You can also type `/compact` to trigger summarization earlier and free up context space. See [the context window](/docs/en/how-claude-code-works#the-context-window) for details on how compaction works.

### Get notified when a session finishes

The desktop app sends an OS notification when a Code session finishes a task and you aren't currently viewing that session. For sessions that belong to a [project](/docs/en/claude-projects#see-what-needs-you-in-overview), you get the project's notifications instead.

### Ask a side question without derailing the session

A side chat lets you ask Claude a question about your session. Claude's answers in a side chat aren't added to the main conversation automatically. Use a side chat to understand a piece of code, check an assumption, or explore an idea.

Press **Cmd+;** on macOS or **Ctrl+;** on Windows to open a side chat, or type `/btw` in the prompt box. The side chat can read everything in the main thread up to that point. When you're done, close the side chat and return to the main session.

Side chats work in local, SSH, WSL, and cloud sessions.

### Watch background tasks

The tasks pane shows the background work running inside the current session: subagents, background shell commands, and [dynamic workflows](/docs/en/workflows). Once the session has background work, [open the **Background tasks** pane](#arrange-your-workspace).

Click any entry to see its output in the subagent pane or stop it. To see what other sessions are doing, use the [sidebar](#work-in-parallel-with-sessions), or ask Claude to [check on them for you](#work-across-sessions).

### Work across sessions

Claude can list your other Code tab sessions, read what each has been doing, and send messages between them. Ask in plain language: "which session touched the auth refactor?", "what did the API session conclude?", or "tell the payments session the schema changed".

You can also ask Claude to rename or archive a session. For example, ask it to archive the sessions whose PRs have merged.

Through this surface, Claude sees only the sessions the desktop app runs itself: local, [SSH](#ssh-sessions), and [WSL](/docs/en/desktop-wsl) sessions in the Code tab. Claude doesn't see cloud sessions, or sessions you started from the terminal CLI or the VS Code extension, even in worktrees of the same project, so with nine terminal worktrees open and two desktop sessions, Claude answering in one of them reports the one other desktop session. Claude never lists the session you're asking from. By default it sees the 20 most recently active sessions and skips archived sessions unless you ask for them. [Cross-session messaging](/docs/en/cross-session-messaging) separately lets Claude message [your other Claude Code sessions](/docs/en/cross-session-messaging#see-which-sessions-claude-can-reach), including terminal sessions.

When Claude messages another session through this surface, Claude Code shows it there as a card labeled with the sending session's title and a link back, so you can always tell where a message came from. If the receiving session is mid-task, Claude Code holds the message and Claude reads it once the current work finishes. The receiving Claude can reply, and Claude Code delivers the reply back through this surface. Claude can't deliver to an archived session, and tells you when a message doesn't go through.

Claude Code applies three safety behaviors across sessions:

* You get an approval card before Claude archives a session, except in Auto mode and Bypass permissions mode, where Claude can archive a session without one. To be asked, switch to Manual.
* Claude Code checks each message from this surface against the receiving session's [inbound controls](/docs/en/cross-session-messaging#control-inbound-messages), even when the receiving session doesn't have [cross-session messaging](/docs/en/cross-session-messaging#availability) itself. If you set [`crossSessionInbound`](/docs/en/settings-reference#crosssessioninbound) to `refuse` in the receiving session, Claude Code drops messages from this surface. Claude Code reports the refusal to the Claude desktop app. Before v2.1.234, Claude Code dropped every message from this surface to a receiving session without cross-session messaging.
* Claude Code quotes each incoming message and attributes it to the session that sent it, and Claude still follows the receiving session's own permission settings when acting on one.

### Start a task that Claude suggests

When Claude notices something worth fixing outside what you're working on, it suggests that work in the chat. If you want the work done, you choose whether it runs in a separate session or in this one.

In local, SSH, and cloud sessions on the [current layout](#check-which-layout-you-have), start it from the suggestion:

* **Run it in a separate session**: click the **Start session** button. To change the environment, model, [worktree](#run-a-session-in-its-own-worktree), or permissions, click the **Options** button first. From a local or SSH session, the new session uses this session's environment by default and appears under this session in the [sidebar](#work-in-parallel-with-sessions).
* **Run several in parallel**: when Claude suggests more than one task together, click the **Start all** button to give each its own session.
* **Handle it in this session**: click the **Do it here** button to send the work to Claude as a message.

On the earlier layout, click the main button on the **Suggested task** card, such as **Send to cloud** or **Start with worktree**, to run the work where the label says. For other choices, including **Do it here**, click the caret beside that button.

### Run long-running tasks in the cloud

For large refactors, test suites, migrations, or other long-running tasks, select an environment under **Cloud** in the [environment selector](#start-a-session) when starting a session. Cloud sessions run on Anthropic-managed infrastructure by default and continue even if you close the app or shut down your computer. Check back anytime to see progress or steer Claude in a different direction. You can also monitor cloud sessions from [claude.ai/code](https://claude.ai/code) or the [Claude mobile app](/docs/en/mobile).

Cloud sessions also support multiple repositories. Choose the repositories:

* **Current layout**: in the row under the prompt box, once you select a cloud environment.
* **[Earlier layout](#check-which-layout-you-have)**: above the prompt box. To add another repository, click **+** beside the selected one.

See [Use Claude Code in the cloud](/docs/en/claude-code-on-the-web) for more on how cloud sessions work, including how to [let a session use a folder on your computer](/docs/en/claude-code-on-the-web#use-a-folder-on-your-computer-from-a-cloud-session). When one body of work needs many cloud sessions, use a [project](/docs/en/claude-projects): Claude starts and tracks the sessions for you from one conversation.

> [!NOTE]
>
> A task in an [SSH session](#ssh-sessions) can also [keep going while Desktop is disconnected](/docs/en/desktop-ssh#leave-a-task-running), but with a Claude account it can stop when its sign-in expires.

### Continue in another surface

To continue a session somewhere else, open the **⋯** menu after the session title or on the session's row in the sidebar:

* Select **Continue in cloud** to start a [cloud session](/docs/en/claude-code-on-the-web) with your conversation carried over as a summary. Before you confirm, the dialog states whether your files move too and whether this session is archived once the cloud one is ready. You can't move a session that runs over [SSH](#ssh-sessions) or in [WSL](/docs/en/desktop-wsl) this way.
* Select **Open in**, then an installed editor or your file manager, to open the session's folder in that app

### Move a chat to Claude Code

To continue a claude.ai chat in the **Code** tab, move it to a new [local session](#start-a-session) or add it to a local session's prompt with `@`. Both options are rolling out gradually.

* **Move the chat**: right-click it in the sidebar's list of chats and select **Move to Claude Code**. If the move succeeds, a new session opens and the original chat is archived. To restore it, select **Move back to Chat** in the [session menu](#continue-in-another-surface). If you move the chat back, the Code session remains.
* **Add the chat**: type `@` in a local session's prompt box and pick the chat. The original chat stays where it is.

Claude Code saves a copy of the chat on your computer, which later sessions can read. The copy can include the chat's files and tool results. Deleting the chat leaves the copy. If your organization sets a [custom data retention period](https://support.claude.com/en/articles/10440198-configure-custom-data-retention-controls-for-enterprise-plans) for chats, that period doesn't apply to the copy.

To remove the copy, delete the session, on [claude.ai/code](https://claude.ai/code) too if it's listed there. Other copies may remain. Anthropic also keeps a copy of the session: see [Data usage](/docs/en/data-usage) for how it's used and [how to delete it](/docs/en/data-usage#data-retention).

### Control which sessions appear on your other devices

A local or [SSH](#ssh-sessions) session shows up on your other devices once [Remote Control](/docs/en/remote-control) connects it. A connected session appears in the session list at [claude.ai/code](https://claude.ai/code) and in the Claude apps on devices signed in to your claude.ai account.

A local or SSH session connects when you turn Remote Control on for it, or when it connects automatically as it starts:

* **You turn it on for that session**: with the session's **Remote Control** switch, or by typing `/remote-control` in its prompt box.
* **It connects when it starts**: new sessions connect automatically based on the [Remote Control dropdown](#choose-what-remote-control-does), unless [`remoteControlAtStartup`](/docs/en/settings-reference#remotecontrolatstartup) is `false` in managed settings. Until you save a choice, Desktop uses `remoteControlAtStartup` from your user or managed settings.

To see whether a session is connected, check the **Remote Control** switch in the **Environment** card of its [session details panel](#see-session-details).

#### Choose what Remote Control does

To set which sessions connect and whether other devices can start one, open **Settings > Code** or **Settings > Claude Code**.

Pick a choice in the **Use Remote Control from your phone and other devices** dropdown:

| Choice | New Desktop sessions connect | Desktop offers your folders to other devices for [new sessions](/docs/en/remote-control#start-a-new-session-from-your-phone-or-browser) |
| :- | :- | :- |
| **Off** | No | No |
| **Only continue existing sessions** | Yes | No |
| **Only start new sessions** | No | Yes |
| **Continue and start new sessions** | Yes | Yes |

If you see the **Connect new sessions to Remote Control** switch instead, turn it on or off to set whether new sessions connect.

#### Keep sessions off your other devices

Turn Remote Control off for one session, for sessions on this computer, or for computers you manage:

* **One session**: turn off its **Remote Control** switch. In a session that connected when it started, typing `/remote-control` leaves Remote Control on and shows `Remote Control is already on. This session connected automatically when it started.` Click **Turn off** on that line to disconnect.
* **New Desktop sessions on this computer**: change the [Remote Control dropdown](#choose-what-remote-control-does) to **Off** or **Only start new sessions**, or turn off the **Connect new sessions to Remote Control** switch. If Desktop asks whether to connect new sessions, select **Keep off**. After you do, sessions you start in Desktop don't connect automatically, even when the `remoteControlAtStartup` setting says to.

  If the dropdown or switch already shows **Off** or **Only start new sessions** and you've never changed either control, Desktop has no saved choice. To keep new sessions from connecting, set `remoteControlAtStartup` to `false` in `~/.claude/settings.json`, which also stops terminal sessions from connecting automatically. Where managed settings set that key to `true`, follow the **Any session on this computer** step.
* **Folders that Desktop offers to other devices**: select **Off** or **Only continue existing sessions** in the [Remote Control dropdown](#choose-what-remote-control-does).
* **Any session on this computer, including the CLI**: set [`disableRemoteControl`](/docs/en/settings-reference#disableremotecontrol) to `true` in `~/.claude/settings.json` to stop sessions from connecting. A session that was already connected when you saved the file can stay connected until you turn Remote Control off for it.
* **Desktop sessions on computers you manage**: if you set `remoteControlAtStartup` to `false` in a computer's [highest-ranked MDM policy or managed settings file](/docs/en/managed-settings#how-claude-code-combines-managed-sources), sessions there don't connect automatically, even when the key is `true` in [server-managed settings](/docs/en/server-managed-settings). Don't use a user-level `HKCU` registry value for this. People can still turn Remote Control on for a session themselves; to prevent that, use the [admin console](#admin-console-controls). Requires Claude Desktop v4.4212.0 or later.

To hide a session that already appears on your other devices, archive it in Desktop. Desktop archives the session's Remote Control copy too, so it leaves the default session list on those devices. To view or delete it there, see [Archive sessions](/docs/en/claude-code-on-the-web#archive-sessions).

### Sessions from Dispatch

Dispatch is retired. To send work from your phone, see [Claude Code on mobile](/docs/en/mobile). To save your Dispatch memory and chats, see the [Dispatch help article](https://support.claude.com/en/articles/13947068).

## Extend Claude Code

Connect external services, add reusable workflows, customize Claude's behavior, and configure preview servers. To manage connectors, skills, and plugins in one place, click **Customize** or **Plugins** in the sidebar. [Cowork](https://claude.com/product/cowork) in the Desktop app sources its skills, plugins, and connectors from this configuration, which syncs through your claude.ai account, not from the CLI's `~/.claude` directory.

To find out where else the skills and plugins enabled for your claude.ai account load, see [Skills synced from claude.ai](/docs/en/skills#how-synced-skills-behave) and [Plugins synced from claude.ai](/docs/en/plugins/loading#synced-plugins).

### Connect external tools

Connectors are [MCP servers](/docs/en/mcp) with a graphical setup flow.

Click **+** next to the prompt box, before or during the session, to add connectors in a local or [SSH](#ssh-sessions) session with a Claude account. Open the connector directory from the entry the menu shows:

* **Add connectors**: select it
* **Connectors**: select it, then **Browse connectors**
* **Neither entry**: click **Plugins** in the sidebar, where the directory lists connectors and plugins together

> [!NOTE]
>
> These cases are covered on other pages:
>
> * **Connectors is grayed out in a WSL session**: see [If the terminal or connectors are unavailable](/docs/en/desktop-wsl#check-for-the-terminal-and-connectors)
> * **Cloud sessions**: see [How connectors reach Claude Code](/docs/en/mcp#how-connectors-reach-claude-code)

Once connected, Claude can read your calendar, send messages, create issues, and interact with your tools directly. You can ask Claude what connectors are configured in your session. To manage or disconnect connectors, click **Customize** or **Plugins** in the sidebar and open the **Connectors** tab. If you don't see a **Connectors** tab, find your connectors in the **Your plugins** section.

For integrations not in the connector directory, [add MCP servers manually](/docs/en/mcp#installing-mcp-servers). You can also [create custom connectors](https://support.claude.com/en/articles/11175166-getting-started-with-custom-connectors-using-remote-mcp).

### Use skills

[Skills](/docs/en/skills) extend what Claude can do. Claude loads them automatically when relevant, or you can invoke one directly: type `/` in the prompt box or click the **+** button and select **Slash commands** to browse what's available. This includes [built-in commands](/docs/en/commands), your [custom skills](/docs/en/skills#create-your-first-skill), project skills from your codebase, and skills from any [installed plugins](/docs/en/plugins/install). Select one and it appears highlighted in the input field. Type your task after it and send as usual.

Local sessions load your personal skills from `~/.claude/skills/`. An [SSH](#ssh-sessions) session reads `~/.claude/skills/` from the remote host's home directory, not from your machine.

Local and cloud sessions also load the skills enabled for your claude.ai account, except local sessions when your organization sets [`disableSideloadFlags`](/docs/en/settings-reference#disablesideloadflags). Cloud sessions load them instead of `~/.claude/skills/`, as [Skills in Cowork and cloud sessions](/docs/en/skills#skills-in-cowork-and-cloud-sessions) describes.

### Install plugins

[Plugins](/docs/en/plugins/overview) are reusable packages that add skills, agents, hooks, MCP servers, and LSP configurations to Claude Code. You can install plugins from the desktop app without using the terminal.

In a local session or an [SSH session](#ssh-sessions), click **+** next to the prompt box. Open the plugin browser from the entry the menu shows:

* **Add plugins**: select it
* **Plugins**: select it, then **Browse plugins**. If that's missing, select **Manage plugins**.

To enable, disable, or uninstall plugins when the **+** menu shows **Plugins**, select **Plugins > Manage plugins**. In a local session, you can also click **Customize** or **Plugins** in the sidebar.

You can scope plugins to your user account, a specific project, or local-only. If your organization manages plugins centrally, those plugins are available in local sessions the same way they are in the CLI, except the ones the desktop app [withholds under `disableSideloadFlags`](/docs/en/settings-reference#disablesideloadflags).

> [!NOTE]
>
> Plugins you install on your computer at user or local scope aren't available in cloud sessions. To use one there, see the **Cloud session** tab under [Install a plugin](/docs/en/plugins/install#install-a-plugin). Plugins aren't available in WSL sessions.

For the full plugin reference including creating your own plugins, see [plugins](/docs/en/plugins/overview).

### Configure preview servers

Claude automatically detects your dev server setup and stores the configuration in `.claude/launch.json` at the root of the folder you selected when starting the session. Preview uses this folder as its working directory, so if you selected a parent folder, subfolders with their own dev servers won't be detected automatically. To work with a subfolder's server, either start a session in that folder directly or add a configuration manually.

To customize how your server starts, for example to use `yarn dev` instead of `npm run dev` or to change the port, edit `.claude/launch.json`. The file supports JSON with comments.

```json theme={null}
{
  "version": "0.0.1",
  "configurations": [
    {
      "name": "my-app",
      "runtimeExecutable": "npm",
      "runtimeArgs": ["run", "dev"],
      "port": 3000
    }
  ]
}
```

You can define multiple configurations to run different servers from the same project, such as a frontend and an API. See the [examples](#examples) below.

#### Auto-verify changes

When `autoVerify` is enabled, Claude automatically verifies code changes after editing files. It takes screenshots, checks for errors, and confirms changes work before completing its response.

Auto-verify is on by default. Disable it per-project by adding `"autoVerify": false` to `.claude/launch.json`, or turn off **Auto-verify changes** in the Browser pane's **⋯** menu. If it isn't there, open **More settings** in that menu.

```json theme={null}
{
  "version": "0.0.1",
  "autoVerify": false,
  "configurations": [
    {
      "name": "my-app",
      "runtimeExecutable": "npm",
      "runtimeArgs": ["run", "dev"],
      "port": 3000
    }
  ]
}
```

When disabled, preview tools are still available and you can ask Claude to verify at any time.

#### Configuration fields

Each entry in the `configurations` array accepts the following fields:

| Field | Type | Description |
| - | - | - |
| `name` | string | A unique identifier for this server |
| `runtimeExecutable` | string | The command to run, such as `npm`, `yarn`, or `node` |
| `runtimeArgs` | string\[] | Arguments passed to `runtimeExecutable`, such as `["run", "dev"]` |
| `port` | number | The port your server listens on. Defaults to 3000 |
| `cwd` | string | Working directory relative to your project root. Defaults to the project root. Use `${workspaceFolder}` to reference the project root explicitly |
| `env` | object | Additional environment variables as key-value pairs, such as `{ "NODE_ENV": "development" }`. Don't put secrets here since this file is committed to your repo. For secrets, see [Set environment variables for dev servers](#set-environment-variables-for-dev-servers). |
| `autoPort` | boolean | How to handle port conflicts. See [Port conflicts](#port-conflicts) |
| `program` | string | A script to run with `node`. See [when to use `program` vs `runtimeExecutable`](#when-to-use-program-vs-runtimeexecutable) |
| `args` | string\[] | Arguments passed to `program`. Only used when `program` is set |
| `url` | string | The address the preview opens instead of `http://localhost:<port>`. See [open the preview at a specific URL](#open-the-preview-at-a-specific-url) |

##### When to use `program` vs `runtimeExecutable`

Use `runtimeExecutable` with `runtimeArgs` to start a dev server through a package manager. For example, `"runtimeExecutable": "npm"` with `"runtimeArgs": ["run", "dev"]` runs `npm run dev`.

Use `program` when you have a standalone script you want to run with `node` directly. For example, `"program": "server.js"` runs `node server.js`. Pass additional flags with `args`.

##### Open the preview at a specific URL

By default, the preview opens `http://localhost:<port>`. Set `url` when your server needs a different address. Common cases are servers that require local HTTPS, apps that use `*.localhost` subdomains, and apps that sign you in through a redirect.

```json theme={null}
{
  "version": "0.0.1",
  "configurations": [
    {
      "name": "my-app",
      "runtimeExecutable": "npm",
      "runtimeArgs": ["run", "dev"],
      "port": 8443,
      "url": "https://localhost:8443"
    }
  ]
}
```

Localhost addresses open directly, exactly like the default port address. This includes `localhost`, any `*.localhost` subdomain, `127.0.0.1`, and `::1`. For security, a localhost `url` must be your server's origin alone, with no path or query. Its port must match the entry's port. To show a specific page, ask Claude to navigate there after the preview opens. A localhost `url` with a path, query, or mismatched port is reported as a configuration error that names the url and shows the fix.

Any other address goes through the same [site approval](#browse-external-sites) as a new site Claude opens in the preview. External addresses may include paths. Organization policies that restrict external sites in the preview still apply.

To preview a server you already run yourself, set `url` without a command. Claude attaches the preview to your running server instead of starting one:

```json theme={null}
{
  "version": "0.0.1",
  "configurations": [
    {
      "name": "my-app",
      "url": "https://app.localhost:3000"
    }
  ]
}
```

The `url` must be `http` or `https`, and must not contain a username or password.

#### Port conflicts

The `autoPort` field controls what happens when your preferred port is already in use:

* **`true`**: Claude finds and uses a free port automatically. Suitable for most dev servers.
* **`false`**: Claude fails with an error. Use this when your server must use a specific port, such as for OAuth callbacks or CORS allowlists.
* **Not set (default)**: your server gets the next free port, as with `true`, except in the one case below. Before Claude Desktop v2.37337.0, Claude asks whether the server needs that exact port instead, then saves your answer in `launch.json`.

If your preferred port is in use and `autoPort` is unset, your server stays stopped when all of these hold:

* You start the server through an `npm`, `yarn`, `pnpm`, or `bun` script.
* Your preferred port is hardcoded in that script, or Claude can't inspect the script.
* You don't pass the port in `runtimeArgs`.

In that case, free the port, remove the hardcoded value, or change `port` to match the script. Setting `"autoPort": true` instead works only for a script that reads `PORT`.

Have your server read its port from the `PORT` environment variable, which carries the assigned port. When Claude moves your server to a different port, it also rewrites a `--port` or `-p` value in `runtimeArgs` to match.

#### Examples

These configurations show common setups for different project types:

> [tab] Next.js
>
> This configuration runs a Next.js app using Yarn on port 3000:
>
> ```json theme={null}
> {
>   "version": "0.0.1",
>   "configurations": [
>     {
>       "name": "web",
>       "runtimeExecutable": "yarn",
>       "runtimeArgs": ["dev"],
>       "port": 3000
>     }
>   ]
> }
> ```

> [tab] Multiple servers
>
> For a monorepo with a frontend and an API server, define multiple configurations. The frontend uses `autoPort: true` so it picks a free port if 3000 is taken, while the API server requires port 8080 exactly:
>
> ```json theme={null}
> {
>   "version": "0.0.1",
>   "configurations": [
>     {
>       "name": "frontend",
>       "runtimeExecutable": "npm",
>       "runtimeArgs": ["run", "dev"],
>       "cwd": "apps/web",
>       "port": 3000,
>       "autoPort": true
>     },
>     {
>       "name": "api",
>       "runtimeExecutable": "npm",
>       "runtimeArgs": ["run", "start"],
>       "cwd": "server",
>       "port": 8080,
>       "env": { "NODE_ENV": "development" },
>       "autoPort": false
>     }
>   ]
> }
> ```

> [tab] Node.js script
>
> To run a Node.js script directly instead of using a package manager command, use the `program` field:
>
> ```json theme={null}
> {
>   "version": "0.0.1",
>   "configurations": [
>     {
>       "name": "server",
>       "program": "server.js",
>       "args": ["--verbose"],
>       "port": 4000
>     }
>   ]
> }
> ```

## Environment configuration

The environment you pick when [starting a session](#start-a-session) determines where Claude executes and how you connect:

* **Local**: runs on your machine with direct access to your files
* **Cloud**: runs on Anthropic-managed infrastructure by default. Sessions continue even if you close the app.
* **SSH**: runs on a remote machine you connect to over SSH, such as your own servers, cloud VMs, or dev containers. A running task can [keep going while Desktop is disconnected](/docs/en/desktop-ssh#leave-a-task-running), but with a Claude account it can stop when its sign-in expires.
* **WSL** (Windows): runs inside a [WSL 2 distribution](/docs/en/desktop-wsl) on your machine, using its Linux toolchain and native paths

### Create a saved environment

A saved environment is an entry in the [environment selector](#start-a-session) that records where Claude runs, so you can start later sessions there. A local or SSH environment also holds the folders Claude works in. Saved local and SSH environments are part of the [current layout](#check-which-layout-you-have), so if you don't see them, check which layout you have and how to get the current one.

If the prompt box is in the middle of the window and you haven't started a session yet, start one in any folder first so the **Environments** submenu appears.

**1. Open the New environment dialog**

Open the dialog with the controls around the prompt box:

* **With the prompt box in the middle of the window**, use the controls under it:
  1. Open the folder menu, the first control.
  2. For a local or SSH environment, if you see **Open a folder**, select it and choose your project folder. Then open the folder menu again.
  3. In the **Environments** submenu, select the **New environment** option.
* **With the prompt box anywhere else**: open the environment selector and select **New environment** at the bottom of its menu

**2. Choose where Claude runs**

In the dialog's **Runs on** dropdown, select **Your computer**, **SSH**, or [**Cloud**](#cloud-sessions). If you see tabs, select **Local**, **SSH**, or **Cloud**.

For SSH, choose a [connection](#ssh-sessions) and a folder on the remote machine.

**3. Save the environment**

Select **Create environment** or **Add environment**.

#### Environments that Desktop creates for you

If the environment selector lists local or SSH environments you didn't create, Desktop created them for you. The first time you open the Code tab in the [current layout](#check-which-layout-you-have), Desktop creates up to eight environments. The environments come from the local and SSH folders you used most in the last month. You can [edit or delete them](#use-edit-or-remove-a-saved-environment).

#### Use, edit, or remove a saved environment

Saved environments are listed in the [environment selector](#start-a-session). If the prompt box is in the middle of the window, open the folder menu, the first control under the box, then the **Environments** submenu.

Find the environment's entry, then use, edit, or remove it:

* **Start a session**: select the entry.
* **Edit or delete**: hover over the entry and click the gear icon. To delete a local or SSH environment, click **Delete environment** in **Edit environment**.
* **Archive cloud environments**: see [Archive an environment](/docs/en/cloud-environments#archive-an-environment).

### Environment variables in local sessions

To set an environment variable for a local session, [add it to a saved local environment](#set-environment-variables-for-local-sessions), then start a new session from that environment.

Variables such as `PATH` and `CLAUDE_CONFIG_DIR` have their own instructions:

| Variable | What to do instead |
| :- | :- |
| `PATH`, the folders your system searches for programs such as `npm` | See [Session not finding installed tools](#session-not-finding-installed-tools). On Windows, Desktop doesn't read PowerShell profiles, so set `PATH` in your user or system environment variables, then quit and reopen Desktop. |
| A variable for an MCP server from [`claude_desktop_config.json`](#mcp-servers-from-the-claude-desktop-chat-app) | Quit Desktop, set it in that server's `env` block, then reopen Desktop |
| [`CLAUDE_CONFIG_DIR`](/docs/en/env-vars#variables) or [`CLAUDE_CODE_TMPDIR`](/docs/en/env-vars#variables) | Set it in [one of the places you'd set a variable for dev servers](#set-environment-variables-for-dev-servers), then quit and reopen Desktop |
| `API_TIMEOUT_MS`, `ANTHROPIC_BASE_URL`, or another variable Desktop sets itself | See [Environment variables Desktop sets itself](#environment-variables-desktop-sets-itself) |

On macOS or Linux, if a variable you set with `export` is missing or wrong in a command Claude runs, see [Exported variable missing or wrong in commands Claude runs](#exported-variable-missing-or-wrong-in-commands-claude-runs).

#### Set environment variables for local sessions

To give local sessions your own environment variables, add them to a saved local environment and start your sessions from it. For a variable that [Desktop sets itself](#environment-variables-desktop-sets-itself), such as `API_TIMEOUT_MS`, Desktop's value can replace yours.

> [!NOTE]
>
> If a new session shows the environment above the prompt box instead of under it, you have the [earlier layout](#check-which-layout-you-have), which has no saved local environments. Use the [local environment editor](#use-the-local-environment-editor) instead.

**1. Open a local environment's form**

* **To create a saved local environment**: select [**New environment**](#create-a-saved-environment), then **Your computer** or **Local**
* **To change one you already have**: find it in the [environment selector](#start-a-session). If the prompt box is in the middle of the window, open the folder menu, the first control under the box, then the **Environments** submenu. Hover over the environment and click the gear icon to open [**Edit environment**](#use-edit-or-remove-a-saved-environment)

**2. Enter the variables**

Select **Environment variables** and enter one `KEY=value` per line. If you see **Done**, select it.

**3. Save the environment**

Select **Create environment** or **Save**.

Only sessions you start from that environment get the variables.

To set a variable for every local session, add it to the [`env` key](/docs/en/env-vars#set-variables-in-settings-files) in your `~/.claude/settings.json` file. Claude Code [ignores the value](/docs/en/settings-reference#how-env-values-interact-with-your-shell) if that variable is already in the environment Desktop starts the session with. See [environment variables](/docs/en/env-vars) for the full list of supported variables.

#### Set environment variables for dev servers

To give a dev server a secret without committing it to [`launch.json`](#configure-preview-servers), set it in one of these places, then restart Desktop:

* **macOS and Linux**: export it in your shell profile
* **Windows**: add it to your user or system environment variables
* **Any platform**: save it in the [local environment editor](#use-the-local-environment-editor), if you can open it

Dev servers don't get the variables you add to a [saved environment](#create-a-saved-environment) or to `~/.claude/settings.json`.

#### Use the local environment editor

To open the local environment editor, click the gear icon on the entry for your own computer, not the one on a saved environment:

* **Selector under the prompt box**: hover over the entry for your computer, the first under **Local**. If a gear icon appears, click it. If not, the editor isn't available, so set the variable for [local sessions](#set-environment-variables-for-local-sessions) or [dev servers](#set-environment-variables-for-dev-servers) another way.
* **Selector above the prompt box**: hover over **Local** and click the gear icon

Enter one `KEY=value` pair per line and click the **Save changes** button. Variables you save here are stored encrypted on your machine. Local sessions get them, but [a value that Desktop sets itself](#environment-variables-desktop-sets-itself) can replace yours. Restart Desktop to give your variables to dev servers.

#### Exported variable missing or wrong in commands Claude runs

If a command Claude runs on macOS or Linux doesn't get a variable you set with `export` in `~/.zshrc` or `~/.bashrc`, or gets the wrong value, try these in order:

**1. Start a new session**

Ask Claude to run the command again.

**2. Quit and reopen Desktop**

Then start a new session.

**3. Check your saved variables**

If a command gets the wrong value, check whether you also set the variable in a [saved environment](#use-edit-or-remove-a-saved-environment) or the [local environment editor](#use-the-local-environment-editor). If so, change the value there and start a new session.

**4. Use a saved environment**

Add the variable to a [saved local environment](#set-environment-variables-for-local-sessions), then start a new session from that environment. For a variable such as `PATH`, `CLAUDE_CONFIG_DIR`, or `API_TIMEOUT_MS`, follow [its own instructions](#environment-variables-in-local-sessions) instead.

Before v2.1.304, Claude Code doesn't pass exported variables to commands, so [check which version the session runs](#claude-code-version-in-the-code-tab).

#### Environment variables Desktop sets itself

If you set `API_TIMEOUT_MS` or `ANTHROPIC_BASE_URL` and nothing changed in your local sessions, it's because Desktop sets those [variables](/docs/en/env-vars#variables), among others, itself. In a local session, Claude Code also [ignores a value you set](/docs/en/settings-reference#how-env-values-interact-with-your-shell) for either variable in a settings file.

* `API_TIMEOUT_MS`: a local session gets `900000`, which is 15 minutes. For a longer timeout, [install the Claude Code CLI](/docs/en/quickstart), [set the variable in your shell](/docs/en/env-vars#set-variables-in-your-shell), and run `claude` in your terminal.
* `ANTHROPIC_BASE_URL`: a local session gets Anthropic's API host when you're signed in with a Claude account. To use a gateway, set up Desktop's [third-party inference configuration](/docs/en/llm-gateway-connect#desktop-app) instead.
* `OTEL_RESOURCE_ATTRIBUTES` and `OTEL_SERVICE_NAME`: see [Set custom attributes in Desktop local sessions](/docs/en/monitoring-usage#set-custom-attributes-in-desktop-local-sessions)

#### Turn off extended thinking

[Extended thinking](/docs/en/model-config#extended-thinking) is enabled by default, which improves performance on complex reasoning tasks but uses additional tokens. To turn it off, set `MAX_THINKING_TOKENS` to `0` in a [saved local environment](#set-environment-variables-for-local-sessions) or the [local environment editor](#use-the-local-environment-editor). Thinking then turns off on the Anthropic API for [models that allow it](/docs/en/model-config#where-you-cant-turn-thinking-off).

On Opus 5, also select effort `high` or lower before you start the session. In the [current layout](#check-which-layout-you-have), open the model picker and select a level under **Effort**. If you started the session at a higher level, start a new one at `high` or lower.

#### Fixed thinking budgets

On models with [adaptive reasoning](/docs/en/model-config#adjust-effort-level), Claude Code ignores the number itself in a positive `MAX_THINKING_TOKENS` value because adaptive reasoning controls thinking depth instead. On Opus 4.6 and Sonnet 4.6, set `CLAUDE_CODE_DISABLE_ADAPTIVE_THINKING` to `1` to use a fixed thinking budget; Fable models, Sonnet 5 and later, Haiku 5.5, and Opus 4.7 and later always use adaptive reasoning and have no fixed-budget mode.

### Local sessions on managed devices

If the entry for your computer is grayed out in the environment selector, with the tooltip **Disabled by your organization**, your administrator has [turned off local sessions](#managed-settings). On Windows the [WSL](/docs/en/desktop-wsl) entry, whose availability on managed devices is [governed separately](/docs/en/admin-setup#wsl-sessions-in-claude-code-desktop), is grayed out the same way.

New sessions default to the first SSH connection if one is configured. If you try to continue an existing local session, Desktop shows a message that local sessions aren't available on this device. [Saved local environments](#create-a-saved-environment) show this error when you select one: `Couldn’t switch environments: the Local environment isn’t available anymore.` Choose an [SSH](#ssh-sessions) or [cloud](#cloud-sessions) environment instead, or contact your IT team.

### Cloud sessions

Cloud sessions continue in the background even if you close the app. Usage counts toward your [subscription plan limits](/docs/en/costs) with no separate compute charges.

To add, edit, or [archive](/docs/en/cloud-environments#archive-an-environment) a cloud environment, open the [environment selector](#use-edit-or-remove-a-saved-environment):

* **Add an environment**: open the [**New environment** dialog](#create-a-saved-environment), then select **Cloud** if the dialog asks where the environment runs
* **Edit or archive one of your own environments**: hover over it and click the gear icon

See [Configure cloud environments](/docs/en/cloud-environments) for details on configuring network access and environment variables.

### SSH sessions

SSH sessions let you run Claude Code on a remote machine while using the desktop app as your interface. This is useful for working with codebases that live on cloud VMs, dev containers, or servers with specific hardware or dependencies.

The following pages cover SSH sessions:

* [SSH sessions](/docs/en/desktop-ssh): check what the remote machine needs, connect, and leave a task running
* [Troubleshoot SSH sessions](/docs/en/desktop-ssh-troubleshooting): look up a message that you see in Desktop
* [Manage SSH sessions for your organization](/docs/en/desktop-ssh-admin): restrict hosts, give your team connections, and review what Desktop puts on a remote machine

## Enterprise configuration

Organizations on Team or Enterprise plans can manage desktop app behavior through admin console controls, managed settings files, and device management policies.

### Admin console controls

These settings are configured through the [admin settings console](https://claude.ai/admin-settings/claude-code):

* **Desktop**: control whether users in your organization can access Claude Code in the desktop app
* **Mobile simulators**: if you see this toggle, use it to [turn off the iOS Simulator pane and Claude's simulator tools](/docs/en/desktop-ios-simulator#turn-off-simulators-in-organization-settings) for your organization
* **Cloud sessions**: enable or disable [cloud sessions](/docs/en/claude-code-on-the-web) for your organization
* **Remote Control**: enable or disable [Remote Control](/docs/en/remote-control) for your organization

In Enterprise organizations that have HIPAA enabled, the **Desktop** toggle is off by default and an [Owner](/docs/en/server-managed-settings#access-control) can turn it on. Applying the [HIPAA configuration](/docs/en/hipaa-setup) can turn the **Desktop** toggle off. If it's off, ask an Owner to turn it on.

**Cloud sessions** and **Remote Control** are also off by default in Enterprise organizations that have HIPAA enabled. With the HIPAA configuration applied, an Owner can turn them on once the organization has the [unified HIPAA configuration](/docs/en/hipaa-setup#cloud-sessions-and-remote-control-under-the-hipaa-configuration).

> [!NOTE]
>
> The OpenTelemetry form for Cowork under **Monitoring** in the admin console's [Data and privacy settings](https://claude.ai/admin-settings/data-privacy-controls) applies to Cowork sessions only. In a Cowork session on this machine, the desktop app passes that collector to Claude Code as `OTEL_*` environment variables, so the form takes effect even though Claude Code in that session [never fetches admin-console settings](#managed-settings).
>
> To export telemetry from Code tab sessions, set `CLAUDE_CODE_ENABLE_TELEMETRY` and the `OTEL_*` variables in the `env` block of your Claude Code managed settings, as shown in [administrator configuration for monitoring](/docs/en/monitoring-usage#administrator-configuration). Local, cloud, and SSH sessions each read [managed settings from different sources](#managed-settings). For the hosts a cloud session can reach, see [network access](/docs/en/cloud-environments#network-access). For the `service.name` that Code tab sessions report, see [service information](/docs/en/monitoring-usage#service-information).
>
> To find out which remote machine an SSH session ran on, see [Attribute telemetry to Desktop SSH sessions](/docs/en/monitoring-usage#attribute-telemetry-to-desktop-ssh-sessions).

### Managed settings

Managed settings override project and user settings and apply to Claude Code sessions in Desktop. You can set these keys in your organization's [managed settings](/docs/en/managed-settings) file or push them remotely through the admin console, unless a key's row says otherwise.

| Key | Description |
| - | - |
| `permissions.disableBypassPermissionsMode` | set to `"disable"` to prevent users from enabling Bypass permissions mode. |
| `disableAutoMode` | set to `"disable"` to make [Auto](/docs/en/permission-modes#eliminate-prompts-with-auto-mode) mode unavailable in the mode selector. Also accepted under `permissions`. |
| `autoMode` | customize what the auto mode classifier trusts and blocks across your organization. See [Configure auto mode](/docs/en/auto-mode-config). |
| `model` | set a [starting model ID for new local sessions](#set-the-model-that-new-sessions-start-on) |
| `browserExternalPageTools` | set to `"disabled"` to prevent Claude from using tools to read or act on external pages in the [Browser pane](#browse-external-sites). Users can still go to external sites themselves, and local dev server previews in the Code tab are unaffected. In [Cowork and chat](#external-browsing-settings-also-apply-to-cowork-and-chat), Claude can't use its tools on pages in the built-in browser, including localhost pages. |
| `disableMobileSimulatorTools` | set to `true` to block Claude's tools for controlling and capturing devices in the [iOS Simulator pane](/docs/en/desktop-ios-simulator#turn-off-simulator-access). The pane stays usable for the user's own taps. The value must be the JSON boolean `true`; the string `"true"` is ignored. |
| `allowMobileSimulatorToolsOutsideSandbox` | set to the JSON boolean `true` to keep Claude's iOS Simulator tools on where you require the sandbox in managed settings. [Set it wherever you require the sandbox](/docs/en/desktop-ios-simulator#keep-simulator-tools-on-with-a-required-sandbox). Requires Claude Desktop v5.1231.0 or later. |
| `disableBrowserExternalNavigation` | set to `true` to block external sites for users and Claude in the [Browser pane](#browse-external-sites). Code tab localhost previews still load. In [Cowork and chat](#external-browsing-settings-also-apply-to-cowork-and-chat), it turns off the built-in browser. HTML files that users open in Desktop's SSH and WSL sessions [don't run scripts](#turn-off-scripts-in-ssh-and-wsl-previews-for-your-organization). For the file pane, that requires Claude Desktop v7.37095.0 or later. The value must be the JSON boolean `true`; the string `"true"` is ignored. |
| `disableRemotePreviewScripts` | set to `true` to [turn off scripts in HTML files](#turn-off-scripts-in-ssh-and-wsl-previews-for-your-organization) that users open in Desktop's SSH and WSL sessions, without turning off external browsing. Desktop doesn't read it from the remote machine or the WSL distribution. The value must be the JSON boolean `true`; the string `"true"` is ignored. Requires Claude Desktop v5.1231.0 or later for the Browser pane, and v7.37095.0 or later for the file pane. |
| `sshConfigs` | pre-configure [SSH connections](/docs/en/desktop-ssh-admin#pre-configure-ssh-connections-for-your-team) that appear in the environment selector. Users can't delete managed connections or edit anything but their own **Worktree folder**. |
| `sshHostCommands` | give users [SSH connections whose host comes from a command](/docs/en/desktop-ssh-admin#distribute-commands-to-your-team), alongside their own. Desktop reads it from the managed settings file or MDM policy on the computer, and ignores it in [server-managed settings](/docs/en/server-managed-settings). Requires Claude Desktop v3.6556.0 or later on macOS or Linux, or v4.16336.0 or later on Windows, signed in with a Claude account. On Windows, Desktop also has to [connect through the OpenSSH client](/docs/en/desktop-ssh#use-your-ssh-configuration). |
| `sshHostAllowlist` | restrict [SSH sessions](/docs/en/desktop-ssh-admin#restrict-which-ssh-hosts-users-can-connect-to) to hosts whose resolved hostname matches one of these patterns. Read from managed settings only. With server-managed settings, [set the same list in both places](#which-ssh-host-allowlists-apply). |
| `disableDesktopLocalSessions` | set to `true` to turn off [Code sessions that run on the device](#local-sessions-on-managed-devices), leaving SSH sessions to other hosts and cloud sessions available. Use the JSON boolean `true`. Read from managed settings only. Requires Claude Desktop v1.37937.0 or later. With server-managed settings, [set it in both places](#keys-that-apply-from-server-managed-settings-and-managed-settings-on-a-computer). |
| `disableSshSavedPasswords` | set to the JSON boolean `true` to stop Desktop from offering to remember SSH passwords and from using saved ones when it connects. Turning it on doesn't delete them. Read from managed settings only. Requires Claude Desktop v1.49585.0 or later. With server-managed settings, [set it in both places](#keys-that-apply-from-server-managed-settings-and-managed-settings-on-a-computer). |
| `desktopMcpServersListScope` | choose where your managed `allowedMcpServers` and `deniedMcpServers` lists apply to the [MCP servers that users add to the desktop app](/docs/en/managed-mcp#local-servers-in-claude-desktop). Requires Claude Desktop v6.28899.2 or later. |
| `managedMcpServers` | push MCP servers to all users of [Claude Desktop on 3P](https://claude.com/docs/third-party/claude-desktop/overview). In each entry, set a transport of `"http"`, `"sse"`, or `"stdio"`, connection details, and optionally a `toolPolicy` map to restrict that server's tools. Deliver this key through Desktop's [device management policy](#device-management-policies) or a Claude apps gateway policy's [`desktop` block](/docs/en/claude-apps-gateway-config#claude-desktop-overlay). For gateway delivery, run Claude Code v2.1.232 or later on the gateway server. Claude Code's [same-named setting](/docs/en/managed-mcp#provide-servers-through-managed-settings) takes different fields. |

If you turn a feature off with one of these four keys in a computer's [highest-ranked MDM policy or managed settings file](/docs/en/managed-settings#how-claude-code-combines-managed-sources), the feature stays off there:

* **`browserExternalPageTools`, `disableMobileSimulatorTools`, `disableBrowserExternalNavigation`**: requires Claude Desktop v4.4212.0 or later
* **`disableRemotePreviewScripts`**: requires Claude Desktop v5.1231.0 or later for the Browser pane

It stays off even when your [server-managed settings](/docs/en/server-managed-settings) leave that key unset or allow the feature. Don't use a user-level `HKCU` registry value for this. To turn the feature back on, remove the value wherever you set it.

You can't use the `env` key in managed settings to choose a provider or the session's model, or to set `CLAUDE_CODE_DISABLE_FEATURE_FLAGS`, in Desktop's local, SSH, WSL, and Cowork sessions.

Which managed settings reach a Desktop session depends on where that session runs. Model restrictions such as [`availableModels`](/docs/en/model-config#restrict-model-selection) are enforced in Desktop's Claude Code sessions the same way as in the terminal CLI; see [surface coverage](/docs/en/model-config#surface-coverage).

* **Local sessions on this machine**: a managed settings file deployed to disk applies. Managed settings pushed remotely through the admin console also reach these sessions on Anthropic's API when the session authenticates with an [eligible login](/docs/en/server-managed-settings#platform-availability). Claude Code then by default [ignores most of the file on disk](/docs/en/managed-settings#how-claude-code-combines-managed-sources).
* **[Cloud sessions](#cloud-sessions)**: receive [server-managed settings](/docs/en/server-managed-settings); device-deployed files don't reach them, because they run on Anthropic-managed VMs. Sessions routed to a [self-hosted environment](/docs/en/self-hosted-environments) also read the managed settings file in the runner image. [How Claude Code combines managed sources](/docs/en/managed-settings#how-claude-code-combines-managed-sources) says when that file applies. Self-hosted sessions on [Amazon Bedrock or Google Cloud's Agent Platform](/docs/en/self-hosted-environments-configuration#what-differs-from-sessions-on-the-anthropic-api) don't receive server-managed settings.
* **[SSH sessions](#ssh-sessions)**: the session reads the managed settings file from the remote host, unless a [higher-ranked source](/docs/en/managed-settings#how-claude-code-combines-managed-sources) takes priority. Desktop itself reads `sshConfigs`, `sshHostAllowlist`, `disableSshSavedPasswords`, and `disableDesktopLocalSessions` on the local machine. If you deliver more than one managed source, see [`sshConfigs`](/docs/en/settings-reference#sshconfigs) for that key and [Keys that apply from server-managed settings and managed settings on a computer](#keys-that-apply-from-server-managed-settings-and-managed-settings-on-a-computer) for the other three.
* **[Cowork](https://claude.com/docs/cowork/overview) sessions**: in a Cowork session on this machine, Claude Code never fetches admin-console settings, even when the user signs in with a Team or Enterprise account, and reads policy deployed to the machine unless your Claude Desktop configuration sets `requireCoworkFullVmSandbox`. Remote Cowork sessions receive neither. See [where and when a policy applies](/docs/en/managed-settings#where-and-when-a-policy-applies) for which device files reach Cowork, and [MCP permission rules](/docs/en/permissions#mcp) for how `Bash` and `WebFetch` rules apply to Cowork's tools.

  If you set `browserExternalPageTools` or `disableBrowserExternalNavigation`, you also [restrict Desktop's built-in browser](#external-browsing-settings-also-apply-to-cowork-and-chat) in chat and in local, full VM sandbox, and remote Cowork sessions. Desktop reads these two keys itself, separately from Claude Code, from the admin console or the machine's Claude Code MDM policy or managed settings file.

To block a claude.ai connector's tools in local and SSH sessions, use your organization's [connector tool controls](/docs/en/mcp#organization-controls-on-connector-tools). [How connectors reach Claude Code](/docs/en/mcp#how-connectors-reach-claude-code) shows which settings govern connectors in each kind of session.

To keep users from overriding `permissions.disableBypassPermissionsMode` or `disableAutoMode`, set it in managed settings. If you set `permissions.disableBypassPermissionsMode` or `disableAutoMode` in the managed settings in force on the local machine, an SSH session's mode selector doesn't offer that mode, whatever the remote host sets.

For the permission, plugin, and delivery keys only a managed source can set, see [Keys only managed settings can set](/docs/en/managed-settings#managed-only-settings).

#### Keys that apply from server-managed settings and managed settings on a computer

Claude Desktop v3.1623.0 or later reads the keys below from both [server-managed settings](/docs/en/server-managed-settings) and Claude Code's [MDM policy or managed settings file](/docs/en/managed-settings#where-each-mechanism-stores-the-policy) on the computer. If you use an MDM policy, set them in Claude Code's, the `com.anthropic.claudecode` domain on macOS or `HKLM\SOFTWARE\Policies\ClaudeCode` on Windows, not in Desktop's own [device management policy](#device-management-policies).

For users on a [third-party provider](/docs/en/third-party-integrations), who don't sign in with a Claude account, see [SSH remote sessions in Claude Desktop on 3P](https://claude.com/docs/third-party/claude-desktop/ssh-remote-sessions).

| Key | What applies | To loosen it |
| - | - | - |
| `sshHostAllowlist` | a host must match each list that you set, with the exceptions under [Which SSH host allowlists apply](#which-ssh-host-allowlists-apply) | add the host to each list that you set |
| `disableDesktopLocalSessions` | `true` on the computer, or in server-managed settings once Desktop has fetched them, turns off local sessions, even when the other says `false` | remove `true` wherever you set it |
| `disableSshSavedPasswords` | `true` on the computer, or in server-managed settings once Desktop has fetched them, turns off saved passwords, even when the other says `false` | remove `true` wherever you set it |

* **An MDM policy for Claude Code and a managed settings file on one computer**: set these keys in the policy. Where the policy sets any policy key, Desktop [by default](/docs/en/settings-reference#managedsourcesbehavior) [ignores these keys in the file](/docs/en/managed-settings#how-claude-code-combines-managed-sources).
* **Versions before v3.1623.0**: set each key in server-managed settings too. [By default](/docs/en/settings-reference#managedsourcesbehavior), once Desktop has fetched them, these keys apply from there alone.
* **The two `disable` keys**: set `true` in server-managed settings and on each computer, so that the key still applies while Desktop has only one source.

##### Which SSH host allowlists apply

Set the same list in server-managed settings and on each computer, because users aren't held to both lists in cases such as these:

* **After each launch, until Desktop has fetched server-managed settings**: keep a list on the computer, because without one Desktop can allow any host. Claude Desktop v4.16336.0 or later also checks hosts against a copy of the server-managed list from an earlier fetch, if it has one under 30 days old. Don't rely on that copy, because users can delete or edit it.
* **A user signs in to another organization or a personal account**: keep a list on the computer, because Desktop doesn't get your server-managed list then.
* **You set [`managedSourcesBehavior`](/docs/en/settings-reference#managedsourcesbehavior) to `"merge"` in your [highest-ranked source](/docs/en/managed-settings#compose-every-managed-source)**: give every source the same list. Desktop [combines the server-managed list with the computer's](/docs/en/settings-reference#sshhostallowlist) and can allow a host that only one of them has.

An empty array counts as a list that no host matches, unlike an unset key, which restricts nothing. To turn SSH sessions off, set an empty array in every source.

#### Set the model that new sessions start on

**Set by admin** next to a model in the model picker means that your managed settings set it as [`model`](/docs/en/model-config#control-the-model-users-run-on). If the label shows, that model comes ahead of the user's last pick when a new local session starts, if they can select it. Users can still pick another model for a session.

To stop setting the model that new sessions start on, follow these steps:

1. Remove the `model` key from each [managed source](/docs/en/managed-settings#how-claude-code-combines-managed-sources) that sets it, and have users restart Claude Desktop.
2. Have each user pick a model before they send a session's first message, in each folder they use. Until then, new sessions can still start on the model you removed.

If your [organization default model](/docs/en/model-config#organization-default-model) overrides user selection, these sessions start on that default when the user can select it, even though your `model` takes precedence in the terminal. To let users choose, also turn off **Always start with the default model and effort level** in [**Organization settings > Models**](https://claude.ai/admin-settings/models) and in each custom role with its own default.

With the override on, a local [scheduled task](/docs/en/desktop-scheduled-tasks) whose model is left on **Default** starts on your `model` value when it runs on schedule or from **Run now**. If your model isn't available to the user, or before Claude Desktop v5.9827.0, the task starts on the organization default, if they can select that. For a run that starts as the app opens, see [Create a scheduled task](/docs/en/desktop-scheduled-tasks#create-a-scheduled-task).

#### Deploy skills for all users

To give every user the same skills in local and SSH sessions, deploy them as [enterprise skills](/docs/en/skills#where-skills-live), which you install once on a machine for all of its users. Install them on the machine where the session runs:

* **Local sessions**: each user's computer
* **SSH sessions**: each remote host

Install each skill at the path for that machine's platform:

| Platform | Path |
| :- | :- |
| macOS | `/Library/Application Support/ClaudeCode/.claude/skills/<skill-name>/SKILL.md` |
| Linux | `/etc/claude-code/.claude/skills/<skill-name>/SKILL.md` |
| Windows | `C:\Program Files\ClaudeCode\.claude\skills\<skill-name>\SKILL.md` |

To confirm that your skills load, test with a skill whose [frontmatter](/docs/en/skills#frontmatter-reference) sets only `name` and `description`. Start a new session and send a message, then type `/` and the first letters of the skill's name in the prompt box. The skill appears in the list.

#### Claude Code settings that behave differently in the Code tab

In a local session, these keys, among others, have a different effect or no visible one, because the Code tab replaces the terminal interface. They still apply in the terminal, so you can leave them set.

| Key | In a local session |
| - | - |
| `askUserQuestionTimeout` | the timeout doesn't apply, so a question from Claude stays open for a user to answer |
| `awaySummaryEnabled` | the key has no effect |
| `companyAnnouncements` | with Claude Desktop v5.1231.0 or later, users see one announcement, picked at random, the first time they open the Code tab after starting the app. The announcements come from the [managed source that applies on their computer](/docs/en/managed-settings#how-claude-code-combines-managed-sources) |
| `defaultShell` | commands that users type after `!` run in a shell that the app chooses: their login shell on macOS and Linux, PowerShell on Windows |
| `fileSuggestion` | the `@` file picker builds its own file list and doesn't run the command you set |
| `modelPicker` | the model picker lists the models available to each user's account. To limit them, set [`availableModels`](/docs/en/model-config#restrict-model-selection). |
| `pluginTrustMessage` | the warning that users see when they install a plugin doesn't include the message you set |
| `prUrlTemplate` | pull request links use the pull request's own URL, not the template |
| `respectGitignore` | the `@` file picker builds its own file list and doesn't read this key |
| `respondToBashCommands` | Claude responds to the output of commands that users run with `!`, whatever the value |
| `showClearContextOnPlanAccept` | users get no clear-context option when they approve a plan |
| `skipDangerousModePermissionPrompt` | the Code tab has its own confirmation for [Bypass permissions mode](#choose-a-permission-mode), and this key doesn't skip it |
| `verbose`, `viewMode` | each user chooses the view under [**Transcript view** in the session menu](#switch-view-modes) |
| `worktree.baseRef`, `worktree.sparsePaths`, `worktree.symlinkDirectories` | not used for the worktree that the Code tab creates for a session |

#### Stop Claude from using Desktop's own tools

To stop Claude from using the tools that Claude Desktop adds to Code sessions, add [deny rules](/docs/en/permissions#mcp) for their MCP servers to the [managed settings that reach the session](/docs/en/managed-settings#how-claude-code-combines-managed-sources). For an SSH session, add the rules to the managed settings that apply on the remote machine. For a WSL session, [extend your managed settings to WSL](/docs/en/admin-setup#wsl-sessions-in-claude-code-desktop).

You can't block Desktop's own tools with [`allowedMcpServers` or `deniedMcpServers`](/docs/en/managed-mcp#how-a-server-is-evaluated).

This example denies servers by the names that Claude Desktop gives them:

```json theme={null}
{
  "permissions": {
    "deny": [
      "mcp__ccd_*", "mcp__terminal", "mcp__scheduled-tasks",
      "mcp__Claude_Browser", "mcp__computer-use", "mcp__claude-in-chrome",
      "mcp__Claude_Code_iOS_Simulator", "mcp__mcp-registry", "mcp__visualize"
    ]
  }
}
```

If a machine has no managed settings yet, also set [`parentSettingsBehavior`](/docs/en/settings-reference#parentsettingsbehavior) to `"merge"`, so that Claude Code keeps applying [the policies that Desktop passes to it](/docs/en/managed-settings#let-an-embedding-host-add-policy). With these rules, Claude also loses the terminal CLI's built-in [`computer-use`](/docs/en/computer-use) and [`claude-in-chrome`](/docs/en/chrome) servers when the CLI reads the same settings.

Desktop can add servers later. To find their names, look for `mcp_server_name` in [`tool_decision` events](/docs/en/monitoring-usage#tool-decision-event). Add a deny rule for each new Desktop server, replacing any space or `.` in its name with `_`.

### Device management policies

IT teams can manage the desktop app through MDM on macOS, group policy on Windows, or a policy file on Linux. Available policies include enabling or disabling the Claude Code feature. On macOS and Windows, policies can also control auto-updates.

* **macOS**: configure via `com.anthropic.claudefordesktop` preference domain using tools like Jamf or Kandji
* **Windows**: configure via registry at `SOFTWARE\Policies\Claude`
* **Linux**: configure via a root-owned file at `/etc/claude-desktop/managed-settings.json`, which holds the policy keys as a JSON object. Desktop refuses the file if anyone but root can write to it or to its folder. It's a different file from Claude Code's [managed settings file](/docs/en/managed-settings).

#### Restrict sign-in to your organization

To restrict which claude.ai organizations can sign in to Claude Desktop, set `forceLoginOrgUUID` in the Claude Desktop policy.

The key requires Claude Desktop v1.2581.0 or later.

On Linux, a policy file that sets only this key reads:

```json /etc/claude-desktop/managed-settings.json theme={null}
{
  "forceLoginOrgUUID": "xxxxxxxx-xxxx-xxxx-xxxx-xxxxxxxxxxxx"
}
```

Replace the placeholder with your claude.ai organization ID, shown in [claude.ai admin settings](https://claude.ai/admin-settings/organization). It's the same ID that Claude Code's [`forceLoginOrgUUID`](/docs/en/settings-reference#forceloginorguuid) setting takes. For macOS and Windows samples that set this key, see [Deploy the Claude Desktop policy](https://claude.com/docs/cowork/hipaa-setup#deploy-the-claude-desktop-policy) in the Cowork guide for HIPAA-ready organizations.

> [!WARNING]
>
> Check the `forceLoginOrgUUID` value before you deploy it. If the ID isn't your organization's, people in your organization can't use Claude Desktop unless they also belong to an organization with that ID. To recover, deploy the correct ID and have them restart Claude Desktop.

If you set the `forceLoginMethod` and `forceLoginOrgUUID` keys only in Claude Code's [managed settings](/docs/en/managed-settings), a developer who already uses a Claude API key or [Claude Console account](https://claude.com/docs/third-party/claude-desktop/claude-api#which-devices-offer-the-claude-api-account-sign-in) in Claude Desktop can keep running Code tab sessions with it.

To require developers to sign in to Claude Desktop with your claude.ai organization, also deploy `forceLoginOrgUUID` in the Claude Desktop policy (in `HKLM` on Windows), with your organization ID. Unless the policy itself [selects the Claude API](https://claude.com/docs/third-party/claude-desktop/claude-api#choose-an-authentication-approach), Claude Desktop stops using a developer's API key or Console account at the app's next launch.

Check three cases before you deploy it:

* **Claude Console organizations**: don't deploy `forceLoginOrgUUID` on its own with a Claude Console organization's ID, or you'd lock your people out of Claude Desktop. See [Which devices offer the Claude API account sign-in](https://claude.com/docs/third-party/claude-desktop/claude-api#which-devices-offer-the-claude-api-account-sign-in) instead.
* **Enterprise Admin Console**: if it delivers your computers' Claude Desktop configuration, update them to Claude Desktop v2.37337.0 or later first, because earlier versions ignore it once this key is set. See [Keep a device on its managed profile](https://claude.com/docs/third-party/claude-desktop/admin-console#keep-a-device-on-its-managed-profile).
* **Third-party providers**: if people set up their own [third-party inference configuration](https://claude.com/docs/third-party/claude-desktop/in-app-configuration) in the app, Claude Desktop ignores that configuration from the next launch after you deploy this key. To keep people on Amazon Bedrock, Google Cloud's Agent Platform, Microsoft Foundry, or an LLM gateway, [deploy a configuration](https://claude.com/docs/third-party/claude-desktop/configuration) to their computers in the same Claude Desktop policy.

#### Restrict sign-in to Claude Console

If you set `forceLoginMethod` to `"console"` in Claude Code's [managed settings](/docs/en/managed-settings), people can still run local Code tab sessions with a claude.ai account. If you set `forceLoginOrgUUID` there to Console organization IDs only, those sessions don't start, but people can still use Chat with that account. To stop both, move the whole app to a third-party (3P) deployment with Claude Console sign-in.

On Claude Desktop v4.16336.0 or later, set these keys in the Claude Desktop policy:

* **`inferenceProvider`**: [set it to `anthropic`](https://claude.com/docs/third-party/claude-desktop/claude-api)
* **`deploymentMode`**: [set it to `3p`](https://claude.com/docs/third-party/claude-desktop/mdm#restrict-a-device-to-one-deployment-mode)
* **`disableDeploymentModeChooser`**: set it to `true` while any device runs an earlier version, because earlier versions ignore `deploymentMode`

Before you deploy, check the 3P column of the [feature comparison](https://claude.com/docs/third-party/claude-desktop/feature-matrix) and read [how your Claude Code settings apply on 3P](https://claude.com/docs/third-party/claude-desktop/code#interaction-with-claude-code%E2%80%99s-own-managed-settings). You can keep `forceLoginMethod` set to `"console"`. Deploy the policy in `HKLM` on Windows and as a [machine profile](https://claude.com/docs/third-party/claude-desktop/mdm#4-deploy-the-configuration) on macOS.

From the app's next launch, people [sign in with Claude Console](https://claude.com/docs/third-party/claude-desktop/claude-api#choose-an-authentication-approach) and can't switch the app to a claude.ai account. They can choose any Console organization, including a personal one, even with Claude Code's `forceLoginOrgUUID` set. To limit that choice, follow [Keep a device on its managed profile](https://claude.com/docs/third-party/claude-desktop/admin-console#keep-a-device-on-its-managed-profile). The Code tab [doesn't list the sessions](https://claude.com/docs/third-party/claude-desktop/data-storage#data-shared-with-standard-claude-desktop) that they started with a claude.ai account.

### Network access requirements

Desktop loads its application code and user content from Anthropic CDN hosts.

```text theme={null}
anthropic.com
*.anthropic.com
claude.ai
*.claude.ai
claude.com
*.claude.com
claude.app
*.claude.app
*.claudeusercontent.com
*.claudemcpcontent.com
```

Traffic other than [voice call](#talk-to-claude-in-a-voice-call) audio is HTTPS on port 443 unless you configure a custom port for [OTLP](/docs/en/monitoring-usage), an LLM gateway, or an MCP server.

For proxy servers, custom certificate authorities, mTLS, the domains the standalone CLI needs, and the [third-party hosts that SSO needs](/docs/en/network-config#network-access-requirements), see [network configuration](/docs/en/network-config).

To reduce the number of firewall wildcards, allow these Anthropic hosts instead. Certain subdomains are dynamically generated and must remain wildcards.

```text theme={null}
anthropic.com
api.anthropic.com
s-cdn.anthropic.com
assets-proxy.anthropic.com
claude.ai
a.claude.ai
assets.claude.ai
downloads.claude.ai
*.livepreview.claude.ai
claude.com
platform.claude.com
sso.claude.com
*.livepreview.claude.app
*.claudeusercontent.com
*.claudemcpcontent.com
```

With either list, also allow these third-party hosts for browser checks:

* **`hcaptcha.com` and `*.hcaptcha.com`**: the [hCaptcha](https://www.hcaptcha.com) check at sign-in. If you block these hosts, sign-in can fail with a "couldn't verify your browser" message.
* **`challenges.cloudflare.com`**: the Cloudflare checks that claude.ai can show before a page loads, including the sign-in page. If you block this host, the check doesn't finish.

[Artifacts](/docs/en/artifacts) can also load fonts and JavaScript libraries from [third-party hosts](/docs/en/network-config#third-party-hosts-for-artifact-fonts-and-libraries).

If your organization has [IP allowlisting](https://support.claude.com/en/articles/13200993-restrict-access-to-claude-with-ip-allowlisting) enabled for Claude, route `bridge.claudeusercontent.com` through the same proxy egress as `claude.ai` and `api.anthropic.com`. If you can't route it that way, add the egress address your proxy uses for that host to your organization's IP allowlist, but only when that address is dedicated to your organization: a shared proxy egress range also admits the proxy vendor's other customers.

Anthropic checks connections to that host against your organization's IP allowlist using the address they arrive from. If your proxy sends traffic for it out through an address that isn't on that allowlist, Claude in Chrome and other features that connect through the bridge stop working while the rest of the app keeps working.

### Authentication and SSO

Team and Enterprise organizations can require SSO for all users. See [authentication](/docs/en/authentication) for plan-level details and [Setting up SSO](https://support.claude.com/en/articles/13132885-setting-up-single-sign-on-sso) for SAML configuration; OIDC setup is covered in the [Claude Enterprise Administrator Guide](https://claude.com/resources/tutorials/claude-enterprise-administrator-guide).

### Data handling

Claude Code processes your code locally in local sessions, or in cloud sessions on Anthropic-managed infrastructure, unless your organization routes them to a [self-hosted environment](/docs/en/self-hosted-environments). Cloud sessions, including in a self-hosted environment, send conversations and code context to Anthropic's API for processing; local and SSH sessions send them to whichever [model provider](#feature-comparison) your deployment configures, Anthropic's API by default. See [data handling](/docs/en/data-usage) for details on data retention, privacy, and compliance.

### Deployment

Desktop can be distributed through enterprise deployment tools:

* **macOS**: deploy the `.pkg` installer through your mobile device management (MDM) tool, as described in [Deploy Claude Desktop for macOS](https://support.claude.com/en/articles/12611117-deploy-claude-desktop-for-macos)
* **Windows**: deploy via the MSIX package. See [Deploy Claude Desktop for Windows](https://support.claude.com/en/articles/12622703-deploy-claude-desktop-for-windows) for enterprise deployment options including silent installation

For the domains to allowlist in your firewall, see [network access requirements](#network-access-requirements) above. For proxy settings, custom certificate authorities, and LLM gateways, see [network configuration](/docs/en/network-config).

For the full enterprise configuration reference, see the [enterprise configuration guide](https://support.claude.com/en/articles/12622667-enterprise-configuration).

#### Run the Code tab on Windows virtual desktops (VDI)

[Local, cloud, and SSH sessions](#environment-configuration) in the Code tab don't need nested virtualization on a Windows virtual desktop. [Cowork](https://claude.com/docs/cowork/overview) and [WSL sessions](/docs/en/desktop-wsl) need nested virtualization for the virtual machine that each uses inside the virtual desktop. You can install and start Desktop without nested virtualization.

To deploy Desktop, add it to your base image and persist its data:

* **Base image**: with administrator rights, run the [provisioning command](https://support.claude.com/en/articles/12622703-deploy-claude-desktop-for-windows) to add the MSIX package to the image
* **User data**: on non-persistent virtual desktops, persist each user's Windows profile. If you use roaming profiles, add a profile container or another tool that persists `%LOCALAPPDATA%`, because roaming profiles exclude it by default. Make sure that your tool persists all of these folders under `%LOCALAPPDATA%`: `Claude-Data`, `Claude-3p`, and `Packages\Claude_pzs8sxrjxfjjc`. If you use FSLogix, check [what it keeps](https://claude.com/docs/third-party/claude-desktop/data-storage#virtual-desktops).

Without those folders, users lose Desktop's data at each Windows sign-in. For example, they sign in to their Claude account again, lose their list of local and SSH sessions, and re-add their own SSH connections. Desktop also can't [rejoin a task](/docs/en/desktop-ssh#continue-a-task-when-you-come-back) still running on a remote machine.

To run Code tab sessions on remote machines instead of on your virtual desktops, [turn off local sessions and distribute SSH connections](/docs/en/desktop-ssh-admin#turn-off-local-sessions-and-distribute-ssh-connections).

> [!NOTE]
>
> For what Cowork shows without nested virtualization, see [Deploy Claude Desktop for Windows](https://support.claude.com/en/articles/12622703-deploy-claude-desktop-for-windows).

## Coming from the CLI?

If you already use the Claude Code CLI, Desktop runs the same underlying engine with a graphical interface. You can run both at once on the same machine and project.

The CLI and Desktop share configuration and project memory via CLAUDE.md files. By default, your [auto memory](/docs/en/memory#storage-location) notes are also available in both when you work in the same repository or folder on your computer. On Windows, notes from a [WSL](/docs/en/desktop-wsl) session usually stay separate from notes saved outside WSL.

### Move a CLI session into Desktop

To move a CLI session into Desktop, run `/desktop` in the terminal with one of these sign-ins:

* **Claude subscription**: Claude Code saves your session, opens it in the desktop app, and exits.
* **Claude Console account or API key**: Claude Code asks what to open in the app, such as a copy of your session or a new session.

The `/desktop` command works on macOS, Windows, and [Linux](/docs/en/desktop-linux) outside WSL, with these limits:

* **ARM64 Windows**: requires Claude Code v2.1.334 or later.
* **Linux**: requires Claude Code v2.1.335 or later and a graphical desktop. On Linux, the command isn't available in Docker, over SSH, or in a [background session](/docs/en/agent-view).
* **Console accounts and API keys**: requires Claude Code v2.1.347 or later, or v2.1.339 or later with [feature-flag fetching](/docs/en/env-vars#features-that-need-feature-flag-fetching) on. With these sign-ins, the command isn't available through an [LLM gateway](/docs/en/llm-gateway).
* **Other providers**: the command isn't available on a [third-party provider](/docs/en/third-party-integrations) or in a [Claude apps gateway](/docs/en/claude-apps-gateway) session.

To open Desktop on the current directory without starting a terminal session, run [`claude --desktop`](/docs/en/cli-reference#cli-flags) in your shell. The `--desktop` flag requires Claude Code v2.1.285 or later and has the same requirements as the `/desktop` command.

With a Claude subscription, you can also open an existing CLI session. Add `--continue` for the most recent conversation in the current directory.

For another session, add `--resume` with the ID that `/status` shows:

```bash theme={null}
claude --desktop --resume <session-id>
```

Claude Code prints `Opening session <session-id> in Claude Desktop`, the session opens in the app, and the command exits. A session name or transcript path doesn't work in place of the ID. Claude Code doesn't move a session that is open in another terminal or still running in the background.

You can also pick up a CLI session from inside Desktop with `/resume`. The command is available in local sessions, not in SSH, WSL, or cloud sessions.

To continue a terminal session in Desktop:

1. Close the session in the terminal.
2. In the Desktop prompt box, type `/resume`. Desktop lists the sessions you started from the CLI on this computer. Search by title, folder, or branch, and preview where each one left off.
3. Select the session. It continues in the app with its full conversation and context.

Desktop continues the same session rather than a copy, so `claude --resume` in the terminal still finds it afterwards.

> [!TIP]
>
> When to use Desktop vs CLI: use Desktop when you want to manage parallel sessions in one window, arrange panes side by side, or review changes visually. Use the CLI when you need scripting, automation, or prefer a terminal workflow.

### CLI flag equivalents

This table shows the desktop app equivalent for common CLI flags.

| CLI | Desktop equivalent |
| - | - |
| `--model sonnet` | Model picker in the row under the prompt box |
| `--resume`, `--continue` | Click a session in the sidebar, or type `/resume` in the prompt box to pick up a session you started from the CLI |
| `--permission-mode` | [Mode selector](#choose-a-permission-mode) |
| `--dangerously-skip-permissions` | Bypass permissions mode. On Pro, Max, and Ultra plans, enable "Allow bypass permissions mode" in **Settings > Code** or **Settings > Claude Code**; on Team and Enterprise plans, organization policy controls it |
| `--add-dir` | [Add folders to a session](#add-folders-to-a-session) in local and SSH sessions, or select [several repositories](#run-long-running-tasks-in-the-cloud) in a cloud session |
| `--agent` | In a new local session, type `@` and select a [user-level subagent](/docs/en/sub-agents#choose-the-subagent-scope) to run the whole session with that subagent's system prompt and tool restrictions. The session runs on the model in the model picker. |
| `--allowedTools`, `--disallowedTools` | No per-session equivalent. Permission rules in [settings files](/docs/en/settings) still apply. |
| `--verbose` | [Verbose view mode](#switch-view-modes) |
| `--print`, `--output-format` | Not available. Desktop is interactive only. |
| `ANTHROPIC_MODEL` env var | Model picker in the row under the prompt box |
| `MAX_THINKING_TOKENS` env var | See [Turn off extended thinking](#turn-off-extended-thinking) |

### Shared configuration

For SSH sessions, see [Use your plugins, MCP servers, skills, and hooks in an SSH session](/docs/en/desktop-ssh#bring-your-setup-to-the-remote-machine).

In local sessions, Desktop and CLI read the same configuration files, so your setup carries over:

* **[CLAUDE.md](/docs/en/memory)** and `CLAUDE.local.md` files in your project are used by both
* **[MCP servers](/docs/en/mcp)** configured in `~/.claude.json` or `.mcp.json` work in both
* **[Hooks](/docs/en/hooks)** and **[skills](/docs/en/skills)** defined in settings apply to both
* **[Settings](/docs/en/settings)** in `~/.claude.json` and `~/.claude/settings.json` are shared. Permission rules, allowed tools, and other settings in `settings.json` apply to Desktop sessions. Some keys [behave differently in the Code tab](#claude-code-settings-that-behave-differently-in-the-code-tab).
* **Models**: in Desktop, select the model from the model picker in the row under the prompt box. You can change the model mid-session from the same picker.

#### MCP servers from the Claude Desktop chat app

The Desktop app loads MCP servers from `claude_desktop_config.json` into local Code tab sessions, alongside servers from `~/.claude.json` and `.mcp.json`. The servers from `claude_desktop_config.json` also load in a [WSL session](/docs/en/desktop-wsl), unless the session [lacks connectors](/docs/en/desktop-wsl#check-for-the-terminal-and-connectors). In a WSL session, those servers run on Windows. In an SSH session, most of them start on the remote machine: see [Plugins, connectors, and MCP servers from Desktop](/docs/en/desktop-ssh#plugins-connectors-and-mcp-servers-from-desktop).

Desktop can run several copies of a server from `claude_desktop_config.json` at once, for example one for chat and another for Cowork and the Code tab. If your server uses a fixed port, a lock file, a data file, or background sync, make sure that several copies can run side by side.

> [!NOTE]
>
> The standalone CLI doesn't load MCP servers from `claude_desktop_config.json`. On macOS and WSL, run `claude mcp add-from-claude-desktop` to copy those servers into `~/.claude.json`. See [Import MCP servers from Claude Desktop](/docs/en/mcp#import-mcp-servers-from-claude-desktop) for the import flow and scope options.

### Feature comparison

This table compares core capabilities between the CLI and Desktop. For a full list of CLI flags, see the [CLI reference](/docs/en/cli-reference).

| Feature | CLI | Desktop |
| - | - | - |
| Permission modes | All modes including `dontAsk` | Manual, Accept edits, Plan, and Auto. `dontAsk` when [you set it as the default](#choose-a-permission-mode). Bypass permissions can also appear on Team and Enterprise plans. To keep it off there, set `permissions.disableBypassPermissionsMode` to `"disable"` in [managed settings](#managed-settings). On Pro, Max, and Ultra plans, enable it with the Settings toggle |
| [Third-party providers](/docs/en/third-party-integrations) | Amazon Bedrock, Google Cloud's Agent Platform, Microsoft Foundry | Anthropic's API by default. For gateway routing, see [connect the desktop app to a gateway](/docs/en/llm-gateway-connect#desktop-app). To run the Code tab on Amazon Bedrock, Google Cloud's Agent Platform, Microsoft Foundry, or a self-hosted LLM gateway, see [Claude Desktop on 3P](https://claude.com/docs/third-party/claude-desktop/overview). |
| [MCP servers](/docs/en/mcp) | `claude mcp add` command or a `.mcp.json` file | Connectors UI for local and SSH sessions, or the [shared configuration files](#shared-configuration) |
| [Plugins](/docs/en/plugins/overview) | `/plugin` command | Plugin manager UI |
| @mention files | With autocomplete | With autocomplete, except for a cloud session's first message |
| File attachments | [Images, by paste or drag](/docs/en/common-workflows#work-with-images) | Images, PDFs |
| Session isolation | [`--worktree`](/docs/en/cli-reference) flag | [Run a session in its own worktree](#run-a-session-in-its-own-worktree) |
| Multiple sessions | Separate terminals | Sidebar tabs |
| Recurring tasks | Cron jobs, CI pipelines | [Scheduled tasks](/docs/en/desktop-scheduled-tasks) |
| Computer use | [Enable via `/mcp`](/docs/en/computer-use) on macOS | [App and screen control](#let-claude-use-your-computer) on macOS and Windows |
| iOS simulator | Drive the simulator via [computer use](/docs/en/computer-use#test-a-simulator-flow) | [iOS Simulator pane](/docs/en/desktop-ios-simulator) opens automatically |
| Scripting and automation | [`--print`](/docs/en/cli-reference), [Agent SDK](/docs/en/headless) | Not available |

### What's not available in Desktop

The following features aren't available in Desktop, except where noted:

* **Third-party providers**: Desktop connects to Anthropic's API by default. To route Desktop through a gateway, or to run the Code tab on Amazon Bedrock, Google Cloud's Agent Platform, Microsoft Foundry, or a self-hosted LLM gateway, follow the links in the [Third-party providers row](#feature-comparison).
* **Linux (beta)**: Computer Use isn't yet available in the Linux desktop app. See [Claude Desktop on Linux](/docs/en/desktop-linux).
* **Inline code suggestions**: Desktop doesn't offer autocomplete-style code completions. It works through conversational prompts and explicit code changes, and can [suggest your next prompt](#accept-a-suggested-prompt) after Claude replies.
* **Agent teams**: coordinated teams, where Claude as the team lead assigns tasks to teammates from a shared task list, are available in the [CLI](/docs/en/agent-teams), not in Desktop. For multi-agent work inside one session, use [dynamic workflows](/docs/en/workflows), which run in Desktop; Claude can also [message and manage your other sessions](#work-across-sessions) directly.
* **Code Mode**: Desktop sessions start without the experimental [Code Mode](/docs/en/code-mode), even if you turn it on in your settings. To use it, run the CLI in a terminal.
* **Terminal-dialog commands**: built-in commands that open an interactive panel in the terminal behave differently in the Code tab. Edit [settings files](/docs/en/settings) directly to manage permission rules and configuration, or run the commands from the standalone CLI.
  * `/config` opens **Settings > Code** or **Settings > Claude Code**.
  * Some other commands, such as `/ide`, reply with `isn't available in this environment`.

## Troubleshooting

The sections below cover issues specific to the desktop app. For runtime API errors that appear in the chat such as `API Error: 500`, `529 Overloaded`, `429`, or `Prompt is too long`, see the [Error reference](/docs/en/errors).

For an SSH connection or session that fails, see [Troubleshoot SSH sessions](/docs/en/desktop-ssh-troubleshooting).

### Check your version

To see which version of the desktop app you're running, do the following:

* **macOS**: click **Claude** in the menu bar, then **About Claude**
* **Windows**: click **Help**, then **About Claude**

Click the version number to copy it to your clipboard.

To update, select **Claude > Check for Updates…** on macOS or **Help > Check for Updates…** on Windows. For a Microsoft Store install, update in the Store. If your organization [turns off auto-updates](#device-management-policies), **Check for Updates…** is hidden, so ask your administrator for the update.

To get new versions sooner on Claude Desktop v4.29.0 or later, set **Release channel** to **Latest**. Go to **Settings > This computer > System**, or to **Settings > Desktop app** if the menu doesn't list **This computer**. For where the setting is available and what to expect when you switch back to **Stable**, see [Choose a release channel](https://support.claude.com/en/articles/10065433-install-claude-desktop#h_ac219b3bde).

#### Claude Code version in the Code tab

To see which version of Claude Code a session runs, type `/status` in a local session in the **Code** tab and read the **Claude Code** row, which shows a version such as `2.1.286`.

To get a newer version for local sessions, [update Desktop](#check-your-version), then start a new session.

In a local session, the **Code** tab runs its own copy of Claude Code, which has its own version number. The desktop app downloads and updates that copy, so it can differ from the `claude` command in your terminal, and updating one doesn't update the other.

### Check which layout you have

If a new session shows the [environment](#start-a-session) above the prompt box instead of under it, you have the earlier layout. To move the environment under the prompt box with a [third-party provider](/docs/en/third-party-integrations), [update Desktop](#check-your-version) to the version for where your sessions run:

* **On your computer**: v3.1623.0 or later
* **On your organization's infrastructure**: v4.29.0 or later, from your administrator. If you don't know where your sessions run, ask your administrator.

In the earlier layout, choose the environment and any project folder or repository above the prompt box, and the permission mode and model in the row under it. The earlier layout lacks the [session details panel](#see-session-details) and [saved local and SSH environments](#create-a-saved-environment).

### 403 or authentication errors in the Code tab

For a card titled `Sign in again to continue`, see [what to do when you're asked to sign in again](/docs/en/errors#claude-code-needs-a-recent-sign-in).

If you see `Error 403: Forbidden` or other authentication failures when using the Code tab:

1. Sign out and back in from the app menu. This is the most common fix.
2. Verify you have an active paid subscription: Pro, Max, Ultra, Team, or Enterprise.
3. If the CLI works but Desktop does not, quit the desktop app completely, not just close the window, then reopen and sign in again.
4. Check your internet connection and proxy settings.

### Blank or stuck screen on launch

If the app opens but shows a blank or unresponsive screen:

1. Restart the app.
2. Check for updates, then restart when the update is ready:
   * **macOS**: select **Claude > Check for Updates…** in the menu bar
   * **Windows**: press the **Alt** key and select **Help > Check for Updates…** in the menu, or update through the Microsoft Store if you installed the app from there
   * **Linux**: [update with apt](/docs/en/desktop-linux#update)
3. On a managed network, confirm your firewall allows the CDN hosts in [network access requirements](#network-access-requirements).
4. On Windows, check Event Viewer for crash logs under **Windows Logs → Application**.

### "Failed to load session"

If you see `Failed to load session`, the selected folder may no longer exist, a Git repository may require Git LFS that isn't installed, or file permissions may prevent access. Try selecting a different folder or restarting the app.

### Claude Code is "newer than the maximum version allowed by your organization"

When the desktop app's [own copy of Claude Code](#claude-code-version-in-the-code-tab) is newer than the limit your organization sets with [`requiredMaximumVersion`](/docs/en/settings-reference#requiredmaximumversion), local sessions fail with an error whose details show this message. Ask your administrator to raise the limit to at least the Claude Code version in the message, or to remove it.

### Session not finding installed tools

If Claude can't find tools like `npm`, `node`, or other CLI commands, verify the tools work in your regular terminal, check that your shell profile properly sets up PATH, and restart the desktop app to reload environment variables.

### Git and Git LFS errors

Sessions that run in their own worktree need Git. If you see "Git is required," install [Git](https://git-scm.com/downloads), or [Git for Windows](https://git-scm.com/downloads/win) on Windows, and try again. On Windows, Claude Desktop versions before 1.49585.0 asked for Git before starting any local session; if you see that prompt and aren't using worktrees, update the app.

If you see "Git LFS is required by this repository but is not installed," install Git LFS from [git-lfs.com](https://git-lfs.com/), run `git lfs install`, and restart the app.

### MCP servers not working on Windows

If MCP server toggles don't respond or servers fail to connect on Windows, check that the server is properly configured in your settings, restart the app, verify the server process is running in Task Manager, and review server logs for connection errors.

### App won't quit

* **macOS**: press Cmd+Q. If the app doesn't respond, use Force Quit with Cmd+Option+Esc, select Claude, and click Force Quit.
* **Windows**: use Task Manager with Ctrl+Shift+Esc to end the Claude process.

### Windows-specific issues

* **PATH not updated after install**: open a new terminal window. PATH updates only apply to new terminal sessions.
* **Concurrent installation error**: if you see an error about another installation in progress but there isn't one, try running the installer as Administrator.

### "Branch doesn't exist yet" when opening in CLI

Cloud sessions can create branches that don't exist on your local machine. Click the branch name in the session and select **Copy branch name**, then fetch it locally:

```bash theme={null}
git fetch origin <branch-name>
git checkout <branch-name>
```

### Still stuck?

* Open Help → Get Support in the desktop app, or visit the [Claude support center](https://support.claude.com/) directly
* For problems that also reproduce in the standalone `claude` CLI, search or file a bug on [GitHub Issues](https://github.com/anthropics/claude-code/issues)

When reporting a problem, include your desktop app version, your operating system, the exact error message, and relevant logs. To save the logs as a zip file, open **Help > Troubleshooting** and select the item that starts with **Show Logs**. Review log excerpts before posting them to a public issue; they can include file paths and other details from your environment.