# Test iOS apps in the simulator
Source: https://code.claude.com/docs/en/desktop-ios-simulator

Claude Code Desktop opens your app in the iOS Simulator pane when Claude builds, runs, or checks it.

> [!NOTE]
>
> The iOS Simulator pane is in public beta in Claude Code Desktop on macOS. It's available on Pro, Max, Ultra, Team, and Enterprise plans, except in Enterprise organizations that have a HIPAA configuration enabled. It isn't available if you use a [third-party provider](/docs/en/third-party-integrations).

The iOS Simulator pane shows your app running in Apple's iOS Simulator next to your conversation in Claude Code Desktop. When Claude builds, installs, launches, or checks your app in a simulator, the pane opens automatically and streams the device screen live. Use it to watch Claude run and test your app, or to tap through the app yourself while Claude keeps working.

In the desktop app, Claude controls the simulator directly, so you don't need [computer use](/docs/en/desktop#let-claude-use-your-computer) and can keep using your screen. From the CLI, Claude reaches the iOS Simulator through [computer use](/docs/en/computer-use#test-a-simulator-flow) instead.

## Requirements

The simulator pane uses Apple's simulator tooling, which the desktop app doesn't include. Before starting a session, make sure you have:

* Claude Desktop v1.24012.0 or later
* A Mac with macOS 15 or later
* [Xcode](https://developer.apple.com/xcode/) with the iOS platform installed, which provides the simulator devices. If Xcode lists no simulators yet, see [The simulator pane says no simulators were found](#the-simulator-pane-says-no-simulators-were-found)
  * Xcode 26.x or Xcode 27 is recommended, and the pane works with either. If you have more than one Xcode installed, see [Choose which Xcode the simulator pane uses](#choose-which-xcode-the-simulator-pane-uses)
  * To test on an iPhone Duo, you need Xcode 27.1 or later. See [Test your app on an iPhone Duo](#test-your-app-on-an-iphone-duo) for what else you need.
  * To test on an Apple TV or Apple Vision Pro simulator, see [Test a tvOS or visionOS app](#test-a-tvos-or-visionos-app) for what else you need

> [!NOTE]
>
> On this page, "device" refers to a simulated iPhone or iPad, not physical hardware. You manage these simulator devices in Device Hub on Xcode 27, or under **Window > Devices and Simulators** on Xcode 26 and earlier.

To use the simulator pane, Claude needs a Claude Desktop session that runs on your Mac, such as a [local session](/docs/en/desktop#environment-configuration). If you use [Projects](/docs/en/claude-projects), see [Test your iOS app from Projects](#test-your-ios-app-from-projects).

### Choose which Xcode the simulator pane uses

If you have more than one Xcode installed, such as Xcode 26.x alongside Xcode 27, the pane uses whichever one `xcode-select` points at. To use a different install, select it by its path.

For example, if the Xcode you want is installed as `/Applications/Xcode-26.4.app`, run this in Terminal:

```bash theme={null}
sudo xcode-select -s /Applications/Xcode-26.4.app
```

Then quit and reopen Claude Desktop so the pane uses the newly selected Xcode.

To check which install is selected, run `xcode-select -p`. It prints the selected install's Developer folder, such as `/Applications/Xcode-26.4.app/Contents/Developer`.

## Run your app in the simulator

You don't need a command or setting to open the simulator pane. Claude opens it when it runs your app in a simulator.

**1. Open your iOS project**

In Claude Code Desktop, open the **Code** tab and start a session with your app's project as the [project folder](/docs/en/desktop#start-a-session). Any project that builds an app for the iOS Simulator works.

**2. Ask Claude to run or test the app**

Phrase the task around running or verifying the app. For example:

```text theme={null}
Build the app and run it in the simulator to check the onboarding flow.
```

**3. Watch the app in the simulator pane**

When the app starts in a simulator, the iOS Simulator pane opens next to the conversation. The first time Claude uses a device, the desktop app might ask you to allow it; see [Grant Claude access to a device](#grant-claude-access-to-a-device). Claude installs the app, taps through it, and reads the screen to verify its own changes while you watch.

When your request is about seeing the app, for example "does the new screen look right?", Claude starts a simulator before it begins the work. After Claude fixes a bug or changes a screen, ask it to verify the change.

The simulator pane shows whichever device the app actually launched in. To test on a specific device, name it in your request, for example "run it on the iPhone SE simulator", and Claude targets that device when it builds and launches.

A device Claude boots also appears in Apple's Simulator app, or in Device Hub on Xcode 27. Claude can install the app on a device you already have booted.

### Open the simulator pane yourself

Once the session has a simulator attached or Claude Code detects iOS app work, select **iOS Simulator** in the session's title bar or [side panel](/docs/en/desktop#arrange-your-workspace).

If the pane isn't showing a device yet, click **Attach simulator**, or click the arrow next to it to pick a specific device; picking a shut-down device boots it. If Xcode or its simulators are missing, the pane shows the setup steps instead and checks them off as you complete them.

### Test your iOS app from Projects

In [Projects](/docs/en/claude-projects), Claude works in the cloud by default, but the simulator runs on your Mac. [Remote Control](/docs/en/remote-control) lets Claude [work on your Mac](/docs/en/claude-projects#run-a-thread-on-your-own-computer) instead, so it can test your app there.

You need Claude Desktop v19.28495.0 or later in addition to the iOS Simulator pane's [requirements](#requirements). On Team and Enterprise plans, [Remote Control must be on for your organization](/docs/en/remote-control#requirements).

To test your app from a project, set up Remote Control on your Mac, then ask Claude to use it:

**1. Turn on Remote Control**

In Claude Desktop, open **Settings > Code** and set the [Remote Control dropdown](/docs/en/desktop#choose-what-remote-control-does) to either **Continue and start new sessions** or **Only start new sessions**.

**2. Add your app's folder**

To let Claude edit files and run commands in your app's folder, add it to the **Folders** list in **Settings > Code**.

**3. Open a project in Claude Desktop**

In the sidebar of Claude Desktop's **Code** tab, select **Projects** and [open or create a project](/docs/en/claude-projects#start-a-new-project-from-scratch).

**4. Ask Claude to test your app**

In the project's conversation, say what to test and tell Claude to use Remote Control, as in this example:

```text theme={null}
Using Remote Control on my Mac, build the app and run it in the simulator to check the onboarding flow.
```

If Claude asks to [work in your app's folder](/docs/en/claude-projects#run-a-thread-on-your-own-computer), allow it.

**5. Watch your app in the iOS Simulator pane**

Claude tests your app in a separate session, called a thread. When the thread appears in the conversation, click it. If you don't see the simulator pane, select **iOS Simulator** from the **⋯** menu in the thread's header.

## Control the simulator yourself

The simulator pane is interactive, not only a viewer. While Claude works, or between tasks, you can:

* Tap and swipe on an iPhone or iPad by clicking and dragging on the device screen
* Press hardware buttons on an iPhone or iPad with the same shortcuts as Apple's Simulator app: **Cmd+Shift+H** for Home, **Cmd+L** to lock, **Cmd+Up Arrow** and **Cmd+Down Arrow** for volume
* Rotate an iPhone or iPad a quarter turn clockwise with the pane's rotate button or **Cmd+Right Arrow**
* Switch which device the pane shows by clicking the device's name at the top of the pane and selecting another device. The list shows each simulator's OS version and whether it's booted
* Save a screenshot with **Cmd+S** or a screen recording with **Cmd+R**, using the pane's capture buttons or the shortcuts; the files are saved to your Desktop
* Stop streaming a device without shutting it down by clicking the device's name at the top of the pane and selecting **Detach simulator**, which returns the pane to its **Attach simulator** state

If the pane's **View** menu lists **Frame rate** and **Resolution**, use them to tune the video stream from the simulator. Lower either setting if the pane strains your Mac. Both settings change how the pane displays the device, not how the app runs.

To show Claude which element of your app's screen you mean, such as a button or a label, add the element to your message. These steps require Claude Desktop v18.58791.0 or later:

1. In the controls under the device, click the **Select element** button. If the pane is too narrow to show the button, open the **More actions** menu under the device and click the **Select element** option.
2. Click the element on the device screen, then click the **Add to chat** button in the card that opens.
3. To tap and swipe in the app again, click the **Select element** button or menu option a second time.

When you send your message, Claude receives details of each element you added, such as a picture of it and its accessibility label and value.

You and Claude drive the same device, so your taps change the app state Claude sees. To have Claude check a specific screen, tap through to it, then ask. While Claude is driving the device, the pane shows a **Claude is using this device** badge above the screen; hold off tapping until the badge clears, so the result reflects the app rather than your input.

### Minimize or close the simulator pane

You can minimize or close the simulator pane, and Claude can still use the device either way.

* If you minimize the pane, the device stays in view at a small size. To minimize the pane or expand it again, see [Minimize a pane](/docs/en/desktop#minimize-a-pane).
* If you close the full-size or minimized pane, the device stays attached and running unless it goes [unused long enough to shut down](#when-simulators-shut-down). To show the device again, [reopen the pane](#open-the-simulator-pane-yourself).

## Turn on iOS services in a simulator

To save memory, Claude Code Desktop can turn off unused iOS services such as iCloud and push notifications when it boots an iPhone or iPad simulator. Most of these services turn on automatically when an installed app needs them. Requires Claude Desktop v19.28495.0 or later.

If your app needs a service that's still off, you can turn it on in these ways:

* **One service**: open **Device > iOS services** in the simulator pane or click the **Some services off** button if you see it. Then select the service.
* **Every service in one simulator**: open **Device > iOS services** and select **Turn all on**.
* **Every service in all simulators**: in the desktop app, open **Settings > Code** or **Settings > Claude Code**, whichever you see. Then turn off the **Save simulator memory** toggle.

If a service shows **On at next start** in the **iOS services** menu, restart the simulator to use it.

## How sessions manage devices

When you run [parallel sessions](/docs/en/desktop#work-in-parallel-with-sessions), the simulator Claude uses in each one depends on whether your prompt names a simulator:

* **Your prompt doesn't name one**: Claude picks a running simulator that no other session is using. Once Claude finishes responding in one session, another session can install its build on the same simulator. Skipping a simulator that another session is using requires Claude Desktop v18.35363.0 or later.
* **Your prompt names one**: if another session is using that simulator, Claude uses it anyway. To give each session its own simulator, name a different one in each session's prompt, such as iPhone 17 and iPhone 17 Pro.

### When every running simulator is in use

If other sessions are using every running simulator, what happens next depends on a limit of about one running simulator per 8 GB of your Mac's memory. A simulator with [some iOS services off](#turn-on-ios-services-in-a-simulator) counts as half a simulator.

Depending on that limit, Claude does one of the following:

* **Below the limit**: Claude boots another simulator
* **At the limit**: Claude boots a shut-down simulator that you named, or one whose device model or iOS version the task needs. Otherwise, if none comes free while Claude does other work, it asks you before booting another.

Asking at the limit requires Claude Desktop v18.35363.0 or later.

### When simulators shut down

Claude Code Desktop shuts down the simulators it booted once they're no longer in use:

* When you quit the app
* When you archive every session that attached the simulator
* 10 minutes after you detach a device from its pane
* After about 60 minutes without use, once Claude is idle in every local session. Use includes a pane showing the device on screen. Requires Claude Desktop v19.9903.0 or later.
  * If attached devices reach one per 8 GB of your Mac's memory, any but the most recently used one can shut down after about 10 minutes without use. A simulator with [some iOS services off](#turn-on-ios-services-in-a-simulator) counts as half a device.

If Device Hub or Apple's Simulator app is running at any of these times, Claude Code Desktop leaves the devices it booted running. When only Device Hub was running and Claude Code Desktop is still open, the devices shut down after Device Hub quits. If Apple's Simulator app was running or you quit Claude Code Desktop before Device Hub quits, Claude Code Desktop doesn't shut them down.

Devices you boot outside Claude Code Desktop, such as in Apple's Simulator app or in Device Hub, aren't shut down automatically. To shut down the attached device right away, click the device's name at the top of the pane and select the **Shut down** item, for example **Shut down iPhone 17**.

## Grant Claude access to a device

Outside [Bypass permissions mode](#simulator-access-in-bypass-permissions-mode), Claude asks for your consent before it first controls a device. To take away Claude's simulator tools, [turn off simulator access](#turn-off-simulator-access).

When you give Claude access to a device, Claude can receive screenshots of it and app debugging data, such as the text of the elements on its screen.

### Allow a device the first time

The first time Claude uses a simulator, the desktop app asks you to allow it, though the app [might not ask in Bypass permissions mode](#simulator-access-in-bypass-permissions-mode). The consent covers controlling that device and taking screenshots of it. Claude's screenshots of the device are sent to Anthropic and kept under your normal conversation retention settings, so don't sign in to real accounts on a device Claude uses.

After you allow a device, Claude's actions on it, such as tapping, typing, and taking screenshots, run without prompts, but you approve launching the app as your [permission mode](#actions-that-follow-your-permission-mode) requires.

### Simulator access in Bypass permissions mode

In Bypass permissions mode, Claude might control a simulator and [take screenshots of it](#allow-a-device-the-first-time) without asking first. To have Claude ask before it uses a simulator that you haven't [explicitly allowed](#allow-a-device-the-first-time), switch to a [permission mode](/docs/en/desktop#choose-a-permission-mode) such as **Manual**.

### Use a device without giving Claude access

To use a device yourself without giving Claude access, click **Attach simulator** in the simulator pane. On the permission screen that opens, your next step depends on which button you see:

* If you see the **Always allow** button, click **Cancel** beside it.
* If you see the **Continue** button, click it, then click **Cancel** in the dialog that follows.

The device attaches and works for your own taps, and Claude's access stays off at least until you restart the desktop app. In [Bypass permissions mode](#simulator-access-in-bypass-permissions-mode), Claude might use the device without asking after you restart the desktop app. To give Claude access, click **Let Claude use it** in the pane.

### Actions that follow your permission mode

Unless [strict sandbox mode blocks them](#test-your-app-with-strict-sandbox-mode-on), three actions follow your session's [permission mode](/docs/en/permissions#permission-modes) even after you allow a device:

* Opening a URL on the device, for example to test a deep link or load a page in the device's Safari, because a URL can carry data off the device.
* Building the app, because `xcodebuild` runs your project's build scripts on your Mac. Checking on a build already in progress doesn't prompt.
* Installing and launching the app, because Claude can run any app it names, not only the one you're building.

### Test your app with strict sandbox mode on

If [Bash sandboxing](/docs/en/sandboxing) and [strict sandbox mode](/docs/en/sandbox-setup#turn-off-the-retry-with-strict-sandbox-mode) are on in your [user, project, or local settings](/docs/en/settings#find-or-create-your-settings-files), Claude's simulator tools refuse the [build, run, and open URL actions](#actions-that-follow-your-permission-mode). Those actions are blocked because they would run on your Mac outside the sandbox.

To keep testing with strict sandbox mode on, run your app on a simulator from Xcode, then ask Claude to tap, type, and take screenshots on that simulator.

To let Claude build and run your app, turn strict sandbox mode off, which also lets Claude [retry shell commands outside the sandbox](/docs/en/sandbox-setup#the-unsandboxed-retry-escape-hatch):

1. In the desktop app, open **Settings > Code** or **Settings > Claude Code**, whichever you see, and turn off the **Strict sandbox mode** toggle. When you turn it off, you change your user settings, which apply across your projects.
2. Remove `"allowUnsandboxedCommands": false` from the `sandbox` object in any user, project, or local settings file that still sets it. If you commit that edit to `.claude/settings.json`, it also applies to your teammates.

### Turn off simulator access

To take away Claude's simulator tools, turn off simulator access in the desktop app's settings.

If the simulator pane shows "Claude's iOS Simulator tools are turned off by your organization.", your organization set one of these settings:

* If your organization requires the [sandbox](/docs/en/sandboxing) in managed settings, Claude's simulator tools [can be off](#keep-simulator-tools-on-with-a-required-sandbox) on Claude Desktop v5.1231.0 or later. You can still tap in the simulator pane yourself.
* If your organization sets Claude Desktop's [`allowedWorkspaceFolders`](https://claude.com/docs/third-party/claude-desktop/configuration#allowedworkspacefolders) policy on the Mac, Claude's simulator tools are off on Claude Desktop v5.1231.0 or later.
* The `disableMobileSimulatorTools` [managed setting](/docs/en/desktop#managed-settings) blocks Claude's simulator tools. The simulator pane stays usable for your own taps, and the setting can't be overridden from within the app.

To turn Claude's simulator tools back on, ask your administrator to remove each of these settings that your organization set. If you're the administrator and you require the sandbox, you can instead [keep simulator tools on with a required sandbox](#keep-simulator-tools-on-with-a-required-sandbox).

If the pane shows "The simulator isn't available while the full VM sandbox is required.", your organization set the `requireCoworkFullVmSandbox` policy key. That key disables the simulator pane and Claude's simulator tools until your administrator removes the key.

### Turn off simulators in Organization settings

On Team and Enterprise plans, an [Owner](/docs/en/server-managed-settings#access-control) who sees the **Mobile simulators** toggle can turn off the iOS Simulator pane and Claude's simulator tools for the organization:

1. Go to [**Organization settings > Claude Code**](https://claude.ai/admin-settings/claude-code).
2. Turn off the **Mobile simulators** toggle.
3. Have members quit and reopen Claude Desktop to apply the change right away.

If a member doesn't reopen the app, Claude's simulator tools turn off when Claude Desktop next checks for the change, about once an hour.

With the toggle off, Claude can still run shell commands such as `xcodebuild` and `xcrun simctl`.

### Keep simulator tools on with a required sandbox

If you require the [sandbox](/docs/en/sandboxing) in managed settings, Claude's iOS Simulator tools can be off on Claude Desktop v5.1231.0 or later. On those versions, the tools are off when you set both `sandbox.enabled: true` and `sandbox.allowUnsandboxedCommands: false` in either of these places:

* **On claude.ai**: [server-managed settings](/docs/en/server-managed-settings) that the desktop app has fetched
* **On the Mac**: the `com.anthropic.claudecode` [MDM profile](/docs/en/managed-settings#where-each-mechanism-stores-the-policy), or the [managed settings file](/docs/en/managed-settings#where-each-mechanism-stores-the-policy) when no such profile [sets a policy key](/docs/en/managed-settings#how-claude-code-combines-managed-sources)

To turn the tools back on and still require the sandbox, set [`allowMobileSimulatorToolsOutsideSandbox`](/docs/en/settings-reference#allowmobilesimulatortoolsoutsidesandbox) to `true` in each place where you set both `sandbox` keys. The desktop app checks claude.ai and the Mac separately.

> [!WARNING]
>
> The build scripts and apps that Claude runs with the simulator tools run on the Mac outside the sandbox.

If you set `disableMobileSimulatorTools` to `true`, or `allowedWorkspaceFolders` on the Mac, remove whichever you set: the tools stay off while either is set, even with `allowMobileSimulatorToolsOutsideSandbox`.

This `managed-settings.json` keeps the required sandbox and turns Claude's simulator tools back on:

```json managed-settings.json theme={null}
{
  "sandbox": {
    "enabled": true,
    "allowUnsandboxedCommands": false
  },
  "allowMobileSimulatorToolsOutsideSandbox": true
}
```

On each Mac, have the user quit and reopen Claude Desktop so it reloads managed settings.

To confirm the change, have a developer open the simulator pane and ask Claude to build and run their app.

If the pane still shows "Claude's iOS Simulator tools are turned off by your organization." after a restart, check for a misconfiguration, for example:

* You require the sandbox in server-managed settings and on the Mac, and you set the key in only one. Add it to both.
* You set the key in the managed settings file on a Mac whose MDM profile sets a policy key. Move it to the profile.
* You set the key to the string `"true"`. Use the Boolean `true`.

## Test your app on an iPhone Duo

You can test your app on an iPhone Duo simulator in the simulator pane and fold the device into each of its poses: closed, half open, and open. To test on one, you need:

* Claude Desktop v4.29.0 or later, which is newer than the v1.24012.0 that the simulator pane itself requires. To update, open **Claude > Check for Updates…**, then restart the app.
* Xcode 27.1 or later with its iOS simulator runtime, which includes the iPhone Duo simulator. For Xcode 27.1, that runtime is iOS 27.1. If it's missing, [download it from Xcode's Components settings](https://developer.apple.com/documentation/xcode/downloading-and-installing-additional-xcode-components). If you have more than one Xcode installed, [select Xcode 27.1 or later](#choose-which-xcode-the-simulator-pane-uses).

To open an iPhone Duo in the pane, name it in your request or [switch the pane to it yourself](#control-the-simulator-yourself). If the list of devices doesn't include an iPhone Duo yet, select **Add simulator…** at the end of that list and choose an iPhone Duo device type.

For example, to have Claude check one screen of your app in each pose:

```text theme={null}
Run the app on the iPhone Duo simulator and check the settings screen closed, half open, and open.
```

### Fold an iPhone Duo

* **Fold it yourself**: click one of the three pose buttons next to the rotate button. Hold the pointer over one to see its name: **Closed**, **Half open**, or **Open**. For an angle between those poses, move the pointer over the pose buttons, then drag the slider that appears above them.
* **Ask Claude to fold it**: ask for one of the three poses, or for a half-open hinge angle from 1 to 179 degrees.

### When Claude asks to export Xcode agent skills

Before a layout check on an iPhone Duo, Claude may ask whether to export Xcode's agent skills to your [personal skills folder](/docs/en/skills#where-skills-live). These skills come with Xcode to guide coding agents, and once they're in that folder, Claude Code loads them in your other projects too. They include a skill for getting your app's layout ready for the iPhone Duo.

## Test a tvOS or visionOS app

You can test a tvOS app on an Apple TV simulator, or a visionOS app on an Apple Vision Pro simulator, in the simulator pane. In addition to the pane's [requirements](#requirements), you need the following:

* Claude Desktop v18.35363.0 or later. If you see an error that ends in `isn’t supported. Use an iPhone or iPad simulator instead.`, open **Claude > Check for Updates…** to update, then restart Claude Desktop.
* The tvOS simulator runtime for an Apple TV, or the visionOS simulator runtime for an Apple Vision Pro. If it's missing, [download it from Xcode's Components settings](https://developer.apple.com/documentation/xcode/downloading-and-installing-additional-xcode-components).
* An Apple TV or Apple Vision Pro simulator. If you don't have one, [create it in Device Hub](https://developer.apple.com/documentation/xcode/managing-your-simulated-and-physical-devices-in-device-hub) on Xcode 27, or under **Window > Devices and Simulators** on Xcode 26 and earlier. From the **Add simulator…** item in the pane's device list, you can create only iOS simulators.

To open an Apple TV or Apple Vision Pro simulator in the pane, tell Claude which simulator to use when you ask it to run your app.

For example, this prompt asks Claude to build a tvOS app and check it on an Apple TV simulator:

```text theme={null}
Build the app, run it on the Apple TV simulator, and check the settings screen.
```

You can also [use the pane's controls](#control-the-simulator-yourself) to switch to an Apple TV or Apple Vision Pro simulator, save screenshots and recordings of it, and detach it.

### Control an Apple TV

To control your tvOS app on an Apple TV simulator, click the buttons on the remote next to the TV screen in the simulator pane. To use your keyboard, click the TV screen first. Press the arrow keys to move, **Return** to select, and **Esc** to go back. Select a text field and type to enter text.

To test swipe and long-press gestures, use a physical Apple TV.

### Control an Apple Vision Pro

To use your visionOS app on an Apple Vision Pro simulator, click the simulator's screen in the simulator pane to tap, and type to enter text. Click and hold to pinch and hold, and drag to pinch and drag. To open Home View, click **Home** under the screen. To test a two-handed zoom, ask Claude to zoom.

To look around or move through the simulated room, click an arrow on the **Look** or **Move** pad next to the simulator's screen, or use your mouse or keyboard:

| Action | Mouse | Keyboard, after you click the screen |
| :- | :- | :- |
| Look around | Right-drag or **Control**-drag on the screen | **Option** with an arrow key |
| Move forward, back, or sideways | Scroll on the screen | **Option+Shift** with an arrow key |

To return to the starting view, click the **Reset view** arrow between the **Look** and **Move** pads.

Claude can tap and type in your app, but it can't look around or move through the room. If your app's window is out of view, look or move until you see it, then ask Claude to check the app.

## Limitations

Claude drives simulated devices only and can't control a physical iPhone or iPad. To test on one, run the app on it from Xcode yourself, then describe what you see or attach a screenshot to the conversation for Claude to work from.

## Troubleshooting

### The simulator pane doesn't open when Claude runs the app

Claude may not have recognized that you wanted to run or test the app, or the simulator tooling may be missing. Check the following:

* State the goal explicitly, for example "run the app in the iOS Simulator and tap through the signup flow".
* Confirm Xcode and the iOS simulators are installed and that you're using a [recommended Xcode version](#requirements).
* If your organization manages Claude Code, the [simulator tools may be disabled by policy](#turn-off-simulator-access). If an Owner [turned off simulators](#turn-off-simulators-in-organization-settings), ask them to turn the **Mobile simulators** toggle back on, then quit and reopen Claude Desktop.
* If you're in an Enterprise organization that has a HIPAA configuration enabled, or you use a [third-party provider](/docs/en/third-party-integrations), the simulator pane isn't available to you.
* The simulator pane requires Claude Desktop v1.24012.0 or later. Open **Claude > Check for Updates…**, then restart the app.

### The simulator pane says no simulators were found

Xcode is installed but has no iOS simulators to list. The simulator pane shows the setup steps to follow and checks them off as each one completes. To install the missing piece manually, download the iOS simulator runtime from Xcode's settings, or run `xcodebuild -downloadPlatform iOS`.

## See also

* [Computer use in Desktop](/docs/en/desktop#let-claude-use-your-computer): screen control for apps without a dedicated pane
* [Computer use from the CLI](/docs/en/computer-use): how the CLI reaches the iOS Simulator
* [Run a session in its own worktree](/docs/en/desktop#run-a-session-in-its-own-worktree): how sessions isolate changes
* [Get started with Claude Code Desktop](/docs/en/desktop-quickstart)