# Claude Desktop on Linux (beta)
Source: https://code.claude.com/docs/en/desktop-linux

Install and update the Claude desktop app on Ubuntu and Debian

> [!NOTE]
>
> Linux support for the Claude desktop app is in beta.

The desktop app on Linux gives you Chat, [Cowork](#cowork-requirements), and Claude Code. In the desktop app, Claude Code has parallel sessions, visual diff review, an integrated terminal and editor, and live app preview. See [Use Claude Code Desktop](/docs/en/desktop) for the feature reference.

## Requirements

* A Debian-based distribution: Ubuntu 22.04 or later, or Debian 12 or later
* x86_64 or arm64

Other Debian-based distributions that meet these requirements may work but aren't officially tested. On distributions that aren't Debian-based, such as Fedora or Arch, run the [CLI](/docs/en/setup#system-requirements) instead. If you work on Windows with WSL 2, install the Windows desktop app and run sessions inside your distribution; see [Claude Code Desktop in WSL](/docs/en/desktop-wsl).

### Cowork requirements

Cowork is the part of the desktop app for [longer agentic work](https://claude.com/docs/cowork/overview). On Linux, Cowork runs those tasks in a virtual machine that the desktop app hosts with QEMU and KVM. To use Cowork, your machine needs:

* **Hardware virtualization**: turned on in your firmware settings. Without it, Cowork reports "Cowork requires hardware virtualization (KVM)".
* **QEMU and UEFI firmware**: `qemu-system-x86`, `ovmf`, and `virtiofsd` on x86_64, or `qemu-system-arm`, `qemu-efi-aarch64`, and `virtiofsd` on arm64. `apt install claude-desktop` installs them by default as recommended packages. If you installed with `--no-install-recommends`, or your system is a minimal image that skips recommended packages, Cowork reports "Cowork requires QEMU" and shows the `apt install` command to run. Ubuntu 22.04 has no `virtiofsd` package; the app uses a bundled copy there.
* **Access to `/dev/kvm`**: add your user to the `kvm` group with `sudo usermod -aG kvm $USER`, then log out and back in. Some desktop environments grant the logged-in user access to `/dev/kvm` without the group, but Cowork also needs `/dev/vhost-vsock`, which only `kvm` group members can open. Join the group even if `/dev/kvm` already works for you.

The app checks these requirements once at launch: restart it after installing packages, and log out and back in after joining the group. If `/dev/vhost-vsock` is missing and your running kernel has no module directory under `/lib/modules`, Cowork reports that the kernel doesn't include the virtualization support Cowork needs and that it can't be added manually. This combination is common on ChromeOS and in container-based Linux environments.

## Install

Install from Anthropic's apt repository so that updates arrive through your system's regular package updates. Open a terminal and run the commands in each step.

**1. Add Anthropic's apt repository**

This step downloads the signing key with `curl` and verifies it with `gpg`, which fresh Debian and Ubuntu installations may not include. If either command reports `command not found`, install both first:

```bash theme={null}
sudo apt install curl gnupg
```

Download Anthropic's signing key:

```bash theme={null}
sudo curl -fsSLo /usr/share/keyrings/claude-desktop-archive-keyring.asc https://downloads.claude.ai/claude-desktop/key.asc
```

The command prints nothing when it succeeds and a `curl:` error when it doesn't. A missing or wrong key makes `apt update` fail later with `NO_PUBKEY BAA929FF1A7ECACE`, so confirm the key downloaded and belongs to Anthropic before continuing:

```bash theme={null}
gpg --show-keys /usr/share/keyrings/claude-desktop-archive-keyring.asc
```

The only fingerprint gpg prints should be `31DDDE24DDFAB679F42D7BD2BAA929FF1A7ECACE`. If gpg prints one of these errors instead, fix it and rerun the `gpg` command:

* **`No such file or directory` or `no valid OpenPGP data found`**: the download failed or returned the wrong content. Confirm your network can reach `downloads.claude.ai`, then rerun the download command.
* **`Permission denied`**: your system saved the key so that only root can read it. Because apt reads the key as a non-root user, `apt update` would fail with `is not signed`. Make the key readable by all users:

  ```bash theme={null}
  sudo chmod a+r /usr/share/keyrings/claude-desktop-archive-keyring.asc
  ```

Register the repository:

```bash theme={null}
echo "deb [arch=amd64,arm64 signed-by=/usr/share/keyrings/claude-desktop-archive-keyring.asc] https://downloads.claude.ai/claude-desktop/apt/stable stable main" | sudo tee /etc/apt/sources.list.d/claude-desktop.list
```

**2. Install the package**

Refresh your package lists:

```bash theme={null}
sudo apt update
```

If `apt update` can't reach or verify a repository that you added for another app, you can still continue. If the error names `downloads.claude.ai`, start again from the first step.

Install the app:

```bash theme={null}
sudo apt install claude-desktop
```

**3. Launch and sign in**

Launch **Claude** from your application launcher, or run `claude-desktop` from a terminal, and sign in with your Anthropic account.

The Linux app signs in the same way as on macOS and Windows: with a claude.ai subscription, or through your organization's SSO. To use Desktop with a Claude API key, Amazon Bedrock, Google Cloud's Agent Platform, Microsoft Foundry, or an LLM gateway instead, see [Claude Desktop on 3P](https://claude.com/docs/third-party/claude-desktop/overview). For proxy servers and custom certificate authorities in those deployments, see [network configuration](/docs/en/network-config).

### Install from a downloaded file

If you can't install through [Anthropic's apt repository](#install), download the Claude Desktop `.deb` package directly from the repository.

This command looks up the newest package for your architecture in the repository index, then downloads it to the current directory:

```bash theme={null}
curl -fLO "https://downloads.claude.ai/claude-desktop/apt/stable/$(curl -s "https://downloads.claude.ai/claude-desktop/apt/stable/dists/stable/main/binary-$(dpkg --print-architecture)/Packages" | grep '^Filename: pool/main/c/claude-desktop/claude-desktop_' | sort -V | tail -n 1 | cut -d' ' -f2)"
```

If the command fails with `Remote file name has no length`, the lookup returned no package path. This can mean the repository index couldn't be fetched, for example when your network blocks `downloads.claude.ai`, or that no package exists for your architecture. Confirm that your network can reach `downloads.claude.ai` and that `dpkg --print-architecture` prints `amd64` or `arm64`; the repository doesn't publish packages for other architectures.

To install without registering Anthropic's apt repository, first create `/etc/default/claude-desktop` with the line `CLAUDE_DESKTOP_ADD_REPO="false"`. Without the repository, apt doesn't deliver new versions; to update, re-run the download command and reinstall, or [register the repository](#install) later.

Then open the downloaded file with your software installer, such as GNOME Software, or install it with apt from the directory that contains the downloaded file:

```bash theme={null}
sudo apt install ./claude-desktop_*.deb
```

If apt reports `E: Unsupported file ./claude-desktop_*.deb given on commandline`, the pattern didn't match a `.deb` file in the current directory. Confirm the download completed, then run the command again from the directory that contains the file.

The `.deb` installs Anthropic's signing key for you at `/usr/share/keyrings/claude-desktop-archive-keyring.asc`. Unless you turned registration off with `CLAUDE_DESKTOP_ADD_REPO`, the package also registers the apt repository, so future updates arrive with your system's [regular package updates](#update).

## Update

The desktop app doesn't update itself on Linux. Updates arrive with your system's regular package updates:

```bash theme={null}
sudo apt update && sudo apt upgrade
```

Your distribution's graphical software updater will also pick up new versions.

## Uninstall

```bash theme={null}
sudo apt remove claude-desktop
```

Uninstalling the package also removes the repository entry and signing key it registered. If you added the repository entry yourself with the [Add Anthropic's apt repository](#install) step, remove it too:

```bash theme={null}
sudo rm /etc/apt/sources.list.d/claude-desktop.list
```

## Troubleshoot

### Unable to locate package claude-desktop

If `sudo apt install claude-desktop` fails with `E: Unable to locate package claude-desktop`, apt didn't find the repository you added. Check the following:

* Run `sudo apt update` after adding the repository. `apt install` on its own doesn't see a repository you added after the last time you ran `apt update`.
* Confirm the repository entry was written. `sudo cat /etc/apt/sources.list.d/claude-desktop.list` should show the `deb` line from the [Add Anthropic's apt repository](#install) step. If the file is empty or missing, run that step again.
* Confirm your architecture is supported. `dpkg --print-architecture` should print `amd64` or `arm64`. The repository doesn't publish packages for other architectures.
* Run `sudo apt update` again and check its output for errors related to `downloads.claude.ai`. A network or key error there means the repository was added but couldn't be reached or verified.

If the repository is in place and reachable and the package is still not found, [install from a downloaded file](#install-from-a-downloaded-file) instead.

### Unmet dependencies

If `apt` stops with `The following packages have unmet dependencies` or `Unsatisfied dependencies`, read which dependency it names:

* `libc6 (>= 2.34)`: your distribution is older than the package supports. Ubuntu 20.04 ships `libc6` 2.31. Upgrade to Ubuntu 22.04 or later, or Debian 12 or later.
* All missing dependencies show `not installable` with an `:amd64` or `:arm64` suffix: you downloaded the `.deb` for a different architecture than your machine's. Run `dpkg --print-architecture` and download the matching `.deb`, or [install from the apt repository](#install), which selects the package for your architecture.

### Running as root without `--no-sandbox` is not supported

If `claude-desktop` exits with this message, you launched it as root. Log in as a regular user and launch it from there.

### Your sign-in won't be saved on this device

Claude Desktop saves your sign-in in your desktop's keyring, such as GNOME Keyring or KDE Wallet. If it can't reach an unlocked keyring, your sign-in isn't saved and you sign in again each time you launch the app. You can fix these keyring problems:

* **No keyring installed, on a desktop other than KDE Plasma**: if you installed with `--no-install-recommends`, or on a minimal image that skips recommended packages, apt didn't install a keyring. Install GNOME Keyring with `sudo apt install gnome-keyring`.
* **KDE Plasma with GNOME Keyring also installed**: KDE Wallet comes with the Plasma desktop. The two keyrings conflict, and Claude Desktop can show this notice even though KDE Wallet works. Remove the extra one with `sudo apt remove gnome-keyring`, then restart your computer.
* **Keyring installed but locked**: unlock it.

After the fix, restart the app and sign in. Then quit and launch it again to confirm the app opens with you still signed in.

### Cowork isn't available

If Cowork shows one of these messages, fix the requirement it names, then restart the app:

* **Cowork requires QEMU**: install the [QEMU and UEFI firmware packages](#cowork-requirements) the message lists.
* **Cowork requires hardware virtualization (KVM)**: turn on [hardware virtualization](#cowork-requirements) in your firmware settings.
* **Claude doesn't have permission to use virtualization (/dev/kvm)**: add your user to the [`kvm` group](#cowork-requirements), then log out and back in.
* **Cowork requires the `vhost_vsock` kernel module**: run `sudo modprobe vhost_vsock`, then restart the app. That loads the module for the current boot only. To load it on every boot, run `echo vhost_vsock | sudo tee /etc/modules-load.d/vhost_vsock.conf`.

## What's not in the Linux beta yet

* **Computer Use**: [app and screen control](/docs/en/desktop#let-claude-use-your-computer) isn't available on Linux.
* **Quick Entry global hotkey**: works on X11. On native Wayland it requires your desktop environment's GlobalShortcuts portal.
* **Fedora and RHEL**: only Debian-based distributions are supported today.

For anything not yet available in the desktop app, the [CLI](/docs/en/quickstart) runs the same Claude Code engine and supports a wider range of Linux distributions; see the [system requirements](/docs/en/setup#system-requirements).