# Get started with the desktop app
Source: https://code.claude.com/docs/en/desktop-quickstart

Install the Claude desktop app, open the Code tab, and start your first Claude Code session on a project folder on your computer.

The desktop app gives you Claude Code with a graphical interface. You can ask Claude to work on the code in a folder on your computer, then review the changes yourself, without using a terminal.

Claude Code is in the **Code** tab at the top of the app's sidebar. This page walks through installing the app and starting your first session there. You need a [Pro, Max, Ultra, Team, or Enterprise subscription](https://claude.com/pricing?utm_source=claude_code\&utm_medium=docs\&utm_content=desktop_quickstart_pricing) to follow along.

> [card] [Download for macOS](https://claude.ai/claude-code/desktop-download?platform=mac\&utm_source=claude_code\&utm_medium=docs)
>
> Universal build for Intel and Apple Silicon

> [card] [Download for Windows](https://claude.ai/claude-code/desktop-download?platform=win\&utm_source=claude_code\&utm_medium=docs)
>
> For x64 processors, and ARM64 on Windows 11

> [card] [Get Claude for Linux (beta)](/docs/en/desktop-linux)
>
> apt or .deb for Ubuntu and Debian

To install on Windows 10 with an ARM64 processor, download the [ARM64 installer](https://claude.ai/claude-code/desktop-download?platform=win-arm64\&utm_source=claude_code\&utm_medium=docs). On Linux, install with apt; see [Claude Desktop on Linux](/docs/en/desktop-linux).

> [!NOTE]
>
> These cases are covered on other pages:
>
> * **Already set up**: see [Use Claude Code Desktop](/docs/en/desktop) for everything the Code tab can do
> * **Want `claude` in your terminal**: [install the CLI](/docs/en/quickstart) separately
> * **Using an Anthropic Console API key or a third-party provider**: see [the exception for the desktop app](/docs/en/feature-availability#features-that-require-a-claude-subscription) in features that require a Claude subscription
> * **Using chat or Cowork**: see the [Claude Help Center](https://support.claude.com/)
> * **Need more on installing or deploying the desktop app**: see the [Claude Desktop support articles](https://support.claude.com/en/collections/16163169-claude-desktop)

## Install

**1. Install and sign in**

On macOS and Windows, download the installer from the links above and run it. On Linux, follow the install steps in [Claude Desktop on Linux](/docs/en/desktop-linux). Launch Claude from your Applications folder on macOS, the Start menu on Windows, or your application launcher on Linux, then sign in with your Anthropic account.

**2. Open the Code tab**

Click the **Code** tab at the top of the sidebar. If the tabs show only icons, hover over one to see its name. If a prompt or an error appears after you click **Code**, follow the matching fix:

* **Prompt to upgrade**: you need to [subscribe to a paid plan](https://claude.com/pricing?utm_source=claude_code\&utm_medium=docs\&utm_content=desktop_quickstart_upgrade) first
* **Prompt to sign in online**: complete the sign-in and restart the app
* **403 error**: see [authentication troubleshooting](/docs/en/desktop#403-or-authentication-errors-in-the-code-tab)

The desktop app includes Claude Code, so you don't need to install Node.js or the CLI to use the Code tab.

## Start your first session

With the Code tab open, choose a project and give Claude something to do. If the prompt box is in the middle of the window, see [where to choose a folder](/docs/en/desktop#start-a-session-from-a-centered-prompt-box).

**1. Choose an environment and folder**

In the [row under the prompt box](/docs/en/desktop#start-a-session), click the first control, the environment selector, and select the top entry in the **Local** group. Then click the project folder control beside the environment selector, select **Open folder…**, and choose your project's directory.

If a new session shows the environment above your prompt box instead of under it, you have the earlier layout. See [Check which layout you have](/docs/en/desktop#check-which-layout-you-have).

> [!TIP]
>
> Start with a small project you know well. It's the fastest way to see what Claude Code can do.

You can also select:

* **Cloud**: Run sessions in the cloud that continue even if you close the app. See [Use Claude Code in the cloud](/docs/en/claude-code-on-the-web) for how cloud sessions work.
* **SSH**: Connect to a remote machine over SSH, such as your own servers, cloud VMs, or dev containers. [Add a connection](/docs/en/desktop-ssh) first. Desktop installs Claude Code on the remote machine automatically the first time you connect. A running task can [keep going while Desktop is disconnected](/docs/en/desktop-ssh#leave-a-task-running), but with a Claude account it can stop when its sign-in expires.
* **WSL** (Windows): Run the session inside a [WSL 2 distribution](/docs/en/desktop-wsl); Claude Code, tools, and git execute on the Linux side with native paths.

**2. Choose a model**

Select a model from the model picker toward the right end of the row under the prompt box. See [models](/docs/en/model-config#available-models) for a comparison of the available models. You can change the model later from the model picker.

**3. Tell Claude what to do**

Type what you want Claude to do:

* `Find a TODO comment and fix it`
* `Add tests for the main function`
* `Create a CLAUDE.md with instructions for this codebase`

A [session](/docs/en/desktop#work-in-parallel-with-sessions) is a conversation with Claude about your code.

**4. Review and accept changes**

Check your [permission mode](/docs/en/desktop#choose-a-permission-mode) in the row under the prompt box to see whether Claude waits for your approval:

* **Auto or Accept edits**: Claude applies its file changes, and an indicator such as `+12 -1` appears so you can review them in the [diff view](/docs/en/desktop#review-changes-with-diff-view)
* **Manual**: Claude proposes each change and waits for your approval before applying it

In Manual mode, you'll see:

1. A diff showing exactly what will change
2. Buttons to approve or decline each change
3. Real-time updates as Claude works through your request

## Now what?

You've made your first edit. For the full reference on everything Desktop can do, see [Use Claude Code Desktop](/docs/en/desktop). Here are some things to try next.

**Interrupt and steer.** You can redirect Claude at any point. Click the stop button to interrupt immediately, or type a correction and press **Enter** to send it without stopping the running action.

**Give Claude more context.** Type `@filename` in the prompt box to pull a specific file into the conversation. The more context Claude has, the better the results. See [Add files and context](/docs/en/desktop#add-files-and-context-to-prompts).

**Use skills for repeatable tasks.** Type `/` or click **+** → **Slash commands** to browse [built-in commands](/docs/en/commands), [custom skills](/docs/en/skills), and plugin skills. Skills are reusable prompts you can invoke whenever you need them, like code review checklists or deployment steps.

**Review changes before committing.** After Claude edits files, a `+12 -1` indicator appears. Click it to open the [diff view](/docs/en/desktop#review-changes-with-diff-view), review modifications file by file, and comment on specific lines. Claude reads your comments and revises. To have Claude review the changes itself, enter [`/code-review`](/docs/en/desktop#review-your-code) in the prompt box.

**Adjust how much control you have.** Your [permission mode](/docs/en/desktop#choose-a-permission-mode) sets how much Claude can do without asking for approval:

* **Auto**: a classifier reviews actions in the background and blocks the risky ones instead of asking you.
* **Manual**: Claude asks before editing files or running commands.
* **Accept edits**: Claude auto-accepts file edits for faster iteration.
* **Plan**: Claude proposes an approach before starting the work, which is useful before a large refactor.

**Add plugins for more capabilities.** Install [plugins](/docs/en/desktop#install-plugins) that add skills, agents, MCP servers, and more.

**Arrange your workspace.** Drag the chat, diff, terminal, file, and browser panes into whatever layout you want. Open the terminal with **Ctrl+\`** to run commands alongside your session, or click a file path to open it. See [Arrange your workspace](/docs/en/desktop#arrange-your-workspace).

**Preview your app.** When you run your dev server in the desktop, your app opens in the Browser pane, which can also [open external sites](/docs/en/desktop#browse-external-sites). Claude can view the running app, test endpoints, inspect logs, and iterate on what it sees. See [Preview your app](/docs/en/desktop#preview-your-app).

**Track your pull request.** After opening a PR, Claude Code monitors CI check results and can automatically fix failures. See [Monitor pull request status](/docs/en/desktop#monitor-pull-request-status).

**Put Claude on a schedule.** Set up [scheduled tasks](/docs/en/desktop-scheduled-tasks) to run Claude automatically on a recurring basis: a daily code review every morning, a weekly dependency audit, or a briefing that pulls from your connected tools.

**Scale up when you're ready.** Open [parallel sessions](/docs/en/desktop#work-in-parallel-with-sessions) from the sidebar to work on multiple tasks at once, optionally each in its own Git worktree, and open the [tasks pane](/docs/en/desktop#watch-background-tasks) to watch the subagents and background commands a session has running. Open a [side chat](/docs/en/desktop#ask-a-side-question-without-derailing-the-session) to ask a question without derailing the main thread. Send [long-running work to the cloud](/docs/en/desktop#run-long-running-tasks-in-the-cloud) so it continues even if you close the app, or [move a session you already started to the cloud](/docs/en/desktop#continue-in-another-surface) if a task takes longer than expected. [Connect external tools](/docs/en/desktop#extend-claude-code) like GitHub, Slack, and Linear to bring your workflow together.

## What's next

* [Use Claude Code Desktop](/docs/en/desktop): permission modes, parallel sessions, diff view, connectors, and enterprise configuration
* [Coming from the CLI?](/docs/en/desktop#coming-from-the-cli): run Desktop and the CLI on the same project, and compare features, flag equivalents, and what's not available in Desktop
* [Troubleshooting](/docs/en/desktop#troubleshooting): solutions to common errors and setup issues
* [Best practices](/docs/en/best-practices): tips for writing effective prompts and getting the most out of Claude Code
* [Common workflows](/docs/en/common-workflows): tutorials for debugging, refactoring, testing, and more