# Schedule recurring tasks in Claude Code Desktop
Source: https://code.claude.com/docs/en/desktop-scheduled-tasks

Set up scheduled tasks in Claude Code Desktop to run Claude automatically on a recurring basis for daily code reviews, dependency audits, or morning briefings.

Scheduled tasks start a new session automatically at a time and frequency you choose. Use them for recurring work like daily code reviews, dependency update checks, or morning briefings that pull from your calendar and inbox.

The Desktop app's **Scheduled tasks** page lists both local scheduled tasks and [cloud scheduled tasks](/docs/en/routines), formerly routines:

* **Local task**: runs on your machine with direct access to your files and tools, but only fires while the app is open and your computer is awake
* **Cloud task**: runs even when your computer is off, and can also start on API calls or GitHub events

This page covers local scheduled tasks; for cloud scheduled tasks and their trigger options, see [Automate work with scheduled tasks](/docs/en/routines).

> [!NOTE]
>
> If your app shows the feature under its [earlier name](/docs/en/routines#where-the-name-routines-still-appears), click **Routines** wherever this page says **Scheduled** and **New routine** where it says **New task**.

## Compare scheduling options

Claude Code offers three ways to schedule recurring or one-off work:

| | [Cloud](/docs/en/routines) | [Desktop](/docs/en/desktop-scheduled-tasks) | [`/loop`](/docs/en/scheduled-tasks) |
| :- | :- | :- | :- |
| Runs on | Cloud, Anthropic-managed by default | Your machine | Your machine |
| Requires machine on | No | Yes | Yes |
| Requires open session | No | No | Yes |
| Persistent across restarts | Yes | Yes | Restored on `--resume`, with [exceptions](/docs/en/scheduled-tasks#limitations) |
| Access to local files | No (fresh clone) | Yes | Yes |
| MCP servers | Connectors configured per task | [Config files](/docs/en/mcp) and connectors | Inherits from session |
| Permission prompts | [Auto mode](/docs/en/routines#permission-prompts-during-a-run) by default | Configurable per task | Inherits from session |
| Customizable schedule | Yes | Yes | Yes |
| Minimum interval | 1 hour | 1 minute when Claude sets it, [1 hour in the forms](/docs/en/desktop-scheduled-tasks#schedule-options) | 1 minute |

> [!TIP]
>
> Use **cloud tasks** for work that should run reliably without your machine. Use **Desktop tasks** when you need access to local files and tools. Use **`/loop`** for quick polling during a session.

> [!NOTE]
>
> By default, local scheduled tasks run against whatever state your working directory is in, including uncommitted changes. To give each run its own [isolated Git worktree](/docs/en/desktop#run-a-session-in-its-own-worktree) instead, select **Worktree** in the task's [**Edit** form](#manage-scheduled-tasks) after you create it. The checkbox is available when the task's folder is a Git repository.

## Create a scheduled task

Local scheduled tasks require Claude Desktop 1.1.5368 or later.

**1. Open the Scheduled tasks page**

In the [**Code** tab](/docs/en/desktop), click **Scheduled** in the sidebar or in the sidebar's **More** menu. If the sidebar shows **Routines** instead of **Scheduled**, click **Routines**, then click **New routine**, and continue with [Full-page form](#full-page-form).

**2. Start a new task**

Click **New task** or **New** to open the **New scheduled task** dialog. Check for these screens before you continue:

* If a menu with **Set up manually** opens, select **Set up manually** to open the dialog.
* If a menu with **Local** and **Cloud** opens, or a full page opens in place of the dialog, go to [Full-page form](#full-page-form).

**3. Name the task**

Enter a name in the **Name** field. Desktop converts it to lowercase kebab-case and uses it as the task's folder name on disk, so the name must be unique across your tasks.

**4. Write the instructions**

In the box below the name, enter what Claude should do when the task runs.

**5. Turn on Only on this computer**

Skip past the **Trigger** card for now and expand **Advanced settings** below it. On the **General** tab, turn on **Only on this computer**. With it on, the task runs on your machine in a local folder.

If the switch is unavailable, clear the repository or the GitHub event or API trigger, because those make the task a [cloud scheduled task](/docs/en/routines).

**6. Pick the local folder**

In the **Local folder** row, select a folder. **Create** stays unavailable until you pick one.

**7. Set the schedule**

Back in the **Trigger** card, select a [schedule preset](#schedule-options).

**8. Choose the permission mode and model**

In the instructions box's toolbar, select a [permission mode](#permissions-for-scheduled-tasks) and model.

* **Permission mode**: if you leave it unchanged, runs use your Claude Code settings.
* **Model**: when **Only on this computer** is on and your account can use a model your organization set in [managed settings](/docs/en/managed-settings), the menu button shows **Default** and that model's name. For example, if your organization set Sonnet 4.6, you see **Default · Sonnet 4.6**. Where Desktop can't name the model, the button reads **Default · Set by admin** instead.

  If you then keep **Default**, Desktop starts runs with your organization's model. A [catch-up run](#missed-runs) that starts as the app opens can use the [runtime default for your account](/docs/en/model-config#default-model-setting) instead.

**9. Create the task**

Click **Create**. If you haven't trusted the folder yet, Desktop asks you to trust it at this point. The task's detail page opens.

If the model menu read **Default · Set by admin** and you want the model's name, click **Run now** on the detail page to run the task at once. Then [open the run's session](#find-a-runs-session), where the row under the prompt box shows the model's name.

On the detail page, click the pencil icon to open the [**Edit** form](#manage-scheduled-tasks). There you can change the **Description** that Desktop filled in from your instructions, select **Worktree**, or switch the schedule to **Manual** or **Custom**.

You can also create a task by describing what you want in any [local Desktop session](/docs/en/desktop#environment-configuration). For example, "set up a daily code review that runs every morning at 9am" creates a recurring task. A request like "remind me at 3pm tomorrow to check the deploy" creates a one-time task that disables itself after it fires.

### Full-page form

If a menu with **Local** and **Cloud** opens, select **Local**. A page titled **New local routine** or **New local scheduled task** opens. Fill in its fields:

* **Name**: enter a name that is unique across your tasks.
* **Description**: enter one.
* **Instructions**: enter what Claude should do when the task runs. In the same box, select the permission mode, the model, and the folder the task runs in.
* **Schedule**: select one of the [schedule options](#schedule-options).

If **Create** is unavailable, hover over it to see what the form still needs. Click **Create**, and the task's detail page opens.

## Schedule options

When you turn on **Only on this computer** under **Advanced settings**, the **Trigger** card offers Hourly, Daily, Weekdays, and Weekly.

To get **Manual** or **Custom** for such a task, open its [**Edit** form](#manage-scheduled-tasks) after you create it. That form and the [full-page form](#full-page-form) offer these six options:

* **Hourly**: runs every hour
* **Daily**: runs every day at the local time you pick
* **Weekdays**: same as Daily but skips Saturday and Sunday
* **Weekly**: shows a time picker and a day picker
* **Manual**: no schedule, only runs when you click **Run now**. Useful for saving a prompt you trigger on demand
* **Custom**: runs on a cron expression that you enter and that is evaluated in your local time, such as `0 9 * * *` for 9:00 AM each day. Write days of the week and months as numbers, since their names aren't accepted. Sunday is `0`, not `7`. The form rejects an expression that runs more often than once per hour.

You can also ask Claude in a local Desktop session to set the schedule. Claude isn't held to the once-per-hour limit and can set a single run at a future time. For example, ask "run the test suite every 30 minutes" or "next Monday at 9am, summarize the pull requests merged since Friday."

## How scheduled tasks run

Local scheduled tasks run on your machine. Desktop checks the schedule every minute while the app is open and starts a fresh session when a task is due, independent of any manual sessions you have open. Each task gets a small delay of a few minutes after the scheduled time to stagger API traffic. The delay is deterministic: the same task always starts at the same offset.

Tasks only run while the desktop app is running and your computer is awake. If your computer sleeps through a scheduled time, the run is skipped. To prevent idle-sleep, turn on **Keep computer awake** in **Settings > Desktop app** or **Settings > This computer > System**. Closing the laptop lid still puts it to sleep.

> [!NOTE]
>
> For tasks that need to run even when your computer is off, or that should trigger on an API call or GitHub event, create a [cloud scheduled task](/docs/en/routines) instead.

If a task's model [requires usage credits](/docs/en/model-config#fable-and-usage-credits) on your plan, Desktop can skip its runs, including **Run now**. To run the task again, open its [detail page](#manage-scheduled-tasks), then switch the model or choose to continue with usage credits.

### Find a run's session

To open the session a run started, go to the task's [detail page](#manage-scheduled-tasks) and click that run's row in the **History** list.

The sidebar's session list can show a **Scheduled** group as well, with one row per task. To open the session of a task's latest run, click the task's row in that group. To show the group, [check which layout you have](/docs/en/desktop#check-which-layout-you-have):

* **Current layout**: open the [**Group and sort** menu](/docs/en/desktop#organize-and-find-sessions), select **Show**, then select **Scheduled**. The group starts collapsed, so click its heading to expand it.
* **Earlier layout**: the group is in the session list with nothing to turn on

In a run's session, you can see what Claude did, review changes, and respond to permission prompts.

## Missed runs

When the app starts or your computer wakes, Desktop checks whether each task missed any runs in the last seven days. If it did, Desktop starts exactly one catch-up run for the most recently missed time and discards anything older. A daily task that missed six days runs once on wake. Desktop shows a notification when a catch-up run starts.

Keep this in mind when writing prompts. A task scheduled for 9am might run at 11pm if your computer was asleep all day. If timing matters, add guardrails to the prompt itself, for example: "Only review today's commits. If it's after 5pm, skip the review and post a summary of what was missed."

## Permissions for scheduled tasks

Each scheduled task has its own [permission mode](/docs/en/desktop#choose-a-permission-mode), which you can set when creating or editing the task. Allow rules from `~/.claude/settings.json` also apply to scheduled task sessions. If a run stalls on a permission prompt, answer it in [the run's session](#find-a-runs-session).

To avoid stalls, click **Run now** after creating a task, watch for permission prompts, and select "always allow" for each one. Future runs skip most of those prompts. You can review and revoke these approvals from the task's detail page. If you select "always allow" on a file edit in the task's folder, only that session moves to **Accept edits**, so set the task's permission mode to **Accept edits**.

MCP tools marked [`requiresUserInteraction`](/docs/en/mcp#require-approval-for-a-specific-tool) prompt on every call and don't offer an always-allow option. Runs that call these tools stall each time.

## Manage scheduled tasks

In the **Code** tab, click **Scheduled** in the sidebar, then click a task in the list to open its detail page. From here you can:

* **Run now**: start the task immediately without waiting for the next scheduled time
* **Status**: toggle between Active and Paused to pause or resume scheduled runs
* **Edit**: change the instructions, schedule, folder, or other settings
* **Review history**: see every past run, including skipped runs. Hover a skipped entry to see why: your computer was asleep, the previous run was still in progress, or other scheduled tasks were already running. Click **Show more** to load older entries.
* **Review allowed permissions**: see and revoke saved tool approvals for this task from the **Always allowed** panel
* **Delete**: remove the task. The sessions the task created are [archived](/docs/en/desktop#organize-and-find-sessions), not deleted. The folder holding the task's `SKILL.md` file stays on disk at `~/.claude/scheduled-tasks/<task-name>/`, or at `scheduled-tasks/<task-name>/` under [`CLAUDE_CONFIG_DIR`](/docs/en/env-vars) if you set that variable. To remove that folder, delete it yourself.

You can also manage tasks by asking Claude, letting a task update itself, or editing a task's prompt on disk:

* **Ask Claude**: list, create, edit, and pause tasks by asking Claude in a local Desktop session. For example, "pause my dependency-audit task" or "show me my scheduled tasks."
* **Let a task update itself**: for a task to change its own schedule or prompt with the `update_scheduled_task` MCP tool, click **Run now** and approve the call each time
* **Edit the prompt on disk**: open `~/.claude/scheduled-tasks/<task-name>/SKILL.md`, or `scheduled-tasks/<task-name>/SKILL.md` under [`CLAUDE_CONFIG_DIR`](/docs/en/env-vars) if you set that variable. The file uses YAML frontmatter for `name` and `description`, with the prompt as the body. Changes take effect on the next run. Schedule, folder, and enabled state are not in this file: change them through the Edit form or ask Claude.

If a local one-time task that has already run isn't on the **Scheduled tasks** page, click the sort icon above the list and select **Include completed**.

## Related resources

* [Cloud scheduled tasks](/docs/en/routines): run tasks in the cloud on a schedule, via API call, or in response to GitHub events, even when your computer is off
* [Run prompts on a schedule](/docs/en/scheduled-tasks): session-scoped scheduling with `/loop` in the CLI
* [Claude Code GitHub Actions](/docs/en/github-actions): run Claude on a schedule in CI instead of on your machine
* [Use Claude Code Desktop](/docs/en/desktop): the full Desktop app guide