# SSH sessions in Claude Desktop
Source: https://code.claude.com/docs/en/desktop-ssh

Run Claude Code on a remote machine over SSH from Claude Desktop, and leave a task running there.

An SSH session runs Claude Code on a remote machine, such as a dev box or a cloud VM, while you work in Claude Desktop on your computer. Use one to work with the code on that machine, or to leave a task running after you close your laptop.

> [!NOTE]
>
> If your organization runs Desktop on a [third-party provider](/docs/en/third-party-integrations), such as Amazon Bedrock, follow the [third-party SSH guide](https://claude.com/docs/third-party/claude-desktop/ssh-remote-sessions) to set up SSH sessions.

## Remote machine requirements

To start an SSH session, you need a remote machine that you can log in to with `ssh` from a terminal on your computer.

The remote machine also needs the following:

| Component | Requirement |
| - | - |
| Platform | Linux, macOS, or Windows on x86_64 or arm64, meeting the [system requirements](/docs/en/setup#system-requirements). If the remote machine runs Windows, check [what works differently](/docs/en/desktop-ssh-admin#windows-remote-machines). |
| SSH server | SFTP enabled |
| Home directory | About 1 GB free, on a file system that isn't mounted `noexec`. When you first connect, Claude Desktop installs Claude Code and a [helper program](/docs/en/desktop-ssh-admin#what-claude-desktop-puts-on-a-remote-machine) in `~/.claude/remote/`. |
| Shell | The shell set for your account has to [run commands sent over SSH](/docs/en/desktop-ssh-troubleshooting#failure-after-login). |
| Network | The [network access that Claude Code requires](/docs/en/network-config#network-access-requirements). If the remote machine runs Linux and needs a proxy or a CA certificate, [set it for SSH sessions](/docs/en/desktop-ssh-troubleshooting#set-a-proxy-or-a-ca-certificate-for-ssh-sessions). |

## Connect to a remote machine and start a session

To start a session on a remote machine, add an SSH connection in Claude Desktop, choose a folder on that machine, and send your task.

> [!WARNING]
>
> Only connect to machines that you trust. Someone who has taken over the remote machine can act as you in Claude, even after you disconnect. While you're connected, they can also use some of Claude's tools on your own computer.

To connect and start a session, follow these steps:

**1. Open the Add SSH connection dialog**

In Desktop's **Code** tab, open the [environment selector](/docs/en/desktop#start-a-session), whose tooltip reads **Runs on** or **Environment**. If the selector is hidden, open the folder menu, the first control under the prompt box, then the **Environments** submenu.

Select **Add SSH connection**. If you don't see it, open the **Other machines** submenu first.

**2. Enter the host**

In the **SSH host** field, enter one of the following:

* A name from `~/.ssh/config`, such as `devbox`
* A `user@hostname` address, such as `dev@build.example.com`
* An `ssh` command that sets only a port, a user, or a key file, such as `ssh -p 2222 -i ~/.ssh/id_ed25519 dev@build.example.com`

For any other `ssh` option, such as `-J`, use a `Host` entry in [`~/.ssh/config`](#use-your-ssh-configuration).

**3. Test the connection**

Select **Test connection**.

While Desktop connects, it can show these dialogs:

* `Connect to SSH host?`: select **Connect** only for a host that you trust
* `Connect to <host> for the first time?`: [check the host key](#check-a-remote-machines-host-key) before you select **Trust and connect**
* A login prompt, if `ssh` needs one: enter the password, key passphrase, or one-time code

If `Connection failed` appears, see [Troubleshoot SSH sessions](/docs/en/desktop-ssh-troubleshooting).

**4. Save the connection**

Select the **Add SSH connection** button.

**5. Choose the project folder**

In the **Select remote folder** dialog, open the folder that contains your code, then select **Select folder**.

If you don't see the dialog, select **Choose folder** beside the environment selector. If a menu opens, select **Folders** if you see it, then the **Open a folder on** item for your connection.

**6. Answer the workspace trust dialog**

If Desktop asks `Trust this workspace?`, select **Trust workspace** if you trust the folder's contents.

**7. Start the session**

Type your task in the prompt box and press **Enter**.

### Open a dev server on the remote machine

To open the remote machine's dev server in your browser, [forward its port](/docs/en/desktop-ssh-troubleshooting#reach-a-port-on-the-remote-machine) to your computer.

### Set the worktree folder on an existing connection

To choose where Desktop creates [worktrees](/docs/en/desktop#run-a-session-in-its-own-worktree) on a remote machine, follow these steps:

1. In the [environment selector](/docs/en/desktop#start-a-session), hover over the connection under **SSH** or **Other machines**, and click the gear icon. If you see **Edit connection…**, select it.
2. In the **Worktree folder** field, enter a folder on the remote machine, such as `~/worktrees`, and select **Save changes**.

On a Windows remote machine, or if your organization restricts which folders sessions may use, Desktop keeps worktrees inside the project folder.

### Check a new host key

A host key proves which machine you're connecting to. To check a new host key, compare the fingerprint that Claude Desktop or `ssh` shows with the machine's own fingerprint.

Desktop's dialog or the `ssh` message names the machine, which can be a [jump host](#use-your-ssh-configuration). To get that machine's own fingerprint, do one of the following:

* **Someone else manages the machine**: ask them for its host key fingerprint
* **You manage it, and it runs Linux or macOS**: run `ssh-keygen -lf /etc/ssh/ssh_host_ed25519_key.pub` on the machine, at its console or over a connection that you already trust. If you were shown an ECDSA or RSA key, replace `ed25519` with `ecdsa` or `rsa`.

If the fingerprints match, select **Trust and connect** or **Trust new key** in Desktop, or answer `yes` in the terminal.

> [!WARNING]
>
> If the fingerprints differ, or you can't check them, don't connect: something may be intercepting the connection.

### Use your SSH config, keys, or a jump host

Except in some cases on Windows, Claude Desktop connects by running the `ssh` program on your computer, so it uses your SSH config, keys, SSH agent, and jump host.

Enter the name of a `Host` entry in the **SSH host** field to connect with that entry's settings, such as `IdentityFile`, `CertificateFile`, `ProxyCommand`, and [`ProxyJump`](/docs/en/desktop-ssh-troubleshooting#timeout-through-a-jump-host). Kerberos sign-in works too, if you've turned it on for the remote machine in your SSH config.

> [!NOTE]
>
> If you sign in with a Claude account on Windows, Desktop can use its built-in SSH client instead of `ssh`, for example when you installed Desktop from the Microsoft Store. To use setups such as `ProxyJump`, Kerberos, and SSH certificates (`CertificateFile`), [connect through Microsoft's OpenSSH client](/docs/en/desktop-ssh-troubleshooting#connect-on-windows-without-the-openssh-client).

Forwarding and `RemoteCommand` work differently from `ssh` in a terminal:

* **Forwarding**: Desktop turns off agent, port, and X11 forwarding on its connection to the remote machine. See [what can stay on](/docs/en/desktop-ssh-admin#forwarding-that-desktop-doesnt-turn-off).
* **`RemoteCommand`**: Desktop skips it. If you use it to get into a container, see [Sessions in a container](/docs/en/desktop-ssh-troubleshooting#sessions-in-a-container).

## Use your plugins, MCP servers, skills, and hooks in an SSH session

Claude Desktop brings part of your setup to an SSH session, and you set up the rest on the remote machine.

### Plugins, connectors, and MCP servers from Desktop

In an SSH session, you can use plugins, connectors, and MCP servers from Claude Desktop as follows:

* **Plugins and skills**: Desktop copies most of your enabled [user-scope](/docs/en/plugins/install#choose-an-install-scope) plugins, and most of your Claude account's [plugins](/docs/en/plugins/install#plugins-from-your-claude-ai-account) and [skills](/docs/en/skills#how-synced-skills-behave), to the remote machine. The session lists the plugins that Desktop omitted. If a plugin's hooks don't run in the session, see [Plugin hooks that don't run in an SSH session](/docs/en/desktop-ssh-troubleshooting#plugin-hooks-that-dont-run-in-an-ssh-session).
* **[Connectors](/docs/en/desktop#connect-external-tools) from your Claude account**: these work while Desktop is connected to the remote machine
* **MCP servers from `claude_desktop_config.json`**: on the remote machine, install the commands that these servers run, because most of the servers start on that machine. If a server is missing from the session, [find out why](/docs/en/desktop-ssh-troubleshooting#mcp-servers-that-are-missing-or-wait-for-sign-in).

> [!WARNING]
>
> Desktop copies plugin and skill files as they are, and sends the arguments and `MCP_` environment variables of the MCP servers in `claude_desktop_config.json` to the remote machine. Keep secrets out of them unless you trust the machine with those secrets.

### Set up skills, hooks, MCP servers, and Git credentials

Claude Desktop doesn't copy the following from your computer, so set them up on the remote machine, then start a new session:

* **Skills in `~/.claude/skills/`**: copy the folder to `~/.claude/` on the remote machine
* **Hooks and settings in `~/.claude/settings.json`**: copy them into the same file on the remote machine. Copy your hook scripts too, and update the script paths in your hooks.
* **MCP servers in `~/.claude.json` or a project's `.mcp.json`**: add them to the same file on the remote machine, and on that machine install the commands that those servers run
* **Git credentials**: set up a credential on the remote machine for commands that need one, such as `git push`, because Desktop connects with SSH agent forwarding off

Only the SSH session itself is signed in through Desktop, so if a hook or script runs `claude`, [sign in to Claude Code](/docs/en/authentication) on the remote machine too. That sign-in is saved on the remote machine until you log out there.

## Continue an SSH session from your phone or browser

To continue an SSH session from your phone or a browser, first check the [Remote Control requirements](/docs/en/remote-control#requirements). Then send the session's first message in Desktop and [connect the session to Remote Control](/docs/en/desktop#control-which-sessions-appear-on-your-other-devices).

In an SSH session, sign-in and long tasks work as follows:

* **Sign-in on the remote machine**: Desktop signs the session in with your Claude account, so you don't sign in to Claude Code there. To run `claude remote-control` yourself in a shell on the remote machine, sign in there first.
* **Long or overnight tasks**: [keep Desktop running, signed in, and connected to the remote machine](#keep-a-task-running-overnight).

## Leave a task running

When you close your laptop, go offline, or quit Claude Desktop, your task can keep running on the remote machine. If you archive or delete the session while Desktop is connected, the task stops.

The task stops if the remote machine restarts, or if that machine ends your processes when your SSH connection closes:

* **Linux remote machine**: ask the machine's administrator whether systemd-logind's `KillUserProcesses` setting is `yes` and applies to your user. If so, ask them to [exempt your user](/docs/en/desktop-ssh-admin#when-the-processes-stop).
* **[Windows remote machine](/docs/en/desktop-ssh-admin#windows-remote-machines)**: with Microsoft's OpenSSH Server 9.5, your task keeps running when the connection closes. With another version or SSH server, keep Desktop connected while the task runs, unless you know that the SSH server lets a program outlive the connection that started it.

### Free memory on the remote machine

To free the memory that a finished SSH session still uses on the remote machine, [archive the session](/docs/en/desktop#archive-a-session) while Claude Desktop is connected to that machine. To have Desktop archive old sessions for you, turn on the [**Archive inactive sessions** setting](/docs/en/desktop#archive-a-session).

### Keep a task running overnight

With a Claude account, Claude Desktop signs Claude Code in on the remote machine, and a task waits or stops when that sign-in expires. Some plans and organizations get a sign-in that lasts up to 30 days. If yours does, it comes at your next sign-in to Desktop with an SSH connection saved.

Desktop doesn't show whether you have the longer sign-in, so do one of the following before you leave:

* **The task needs six hours or less**: before you close your laptop or quit Desktop, send your last message, then wait two minutes after Claude starts to respond, so that Desktop can renew the sign-in.
* **The task needs more than six hours**: keep Desktop running and connected, and your computer awake and online with the lid open, so that Desktop can renew the sign-in. For the machine and any jump host, use a login that doesn't ask for a password, passphrase, or code, so that Desktop can reconnect after a network loss.

Desktop doesn't show how much time the sign-in has left, so for a task that must not stop, start a [cloud session](/docs/en/desktop#run-long-running-tasks-in-the-cloud).

### Reduce permission prompts and questions

Claude can stop to ask you something in every permission mode. To have Claude ask less often while you're away, do one or both of the following:

* **Allow more steps**: choose [Auto mode](/docs/en/desktop#choose-a-permission-mode), or add [allow rules](/docs/en/permissions#manage-permissions) to `~/.claude/settings.json` on the remote machine
* **Deny steps that need your approval**: before you start the session, set [`permissions.denyInsteadOfPrompting`](/docs/en/settings-reference#permissions-denyinsteadofprompting) to `true` in the remote machine's `~/.claude/settings.json`. Requires Claude Code v2.1.319 or later on the remote machine.

If you set the `permissions.denyInsteadOfPrompting` key, remove it when you're back. Until then, Claude Code denies steps that need your approval and [omits its question and plan tools](/docs/en/settings-reference#what-else-denyinsteadofprompting-stops).

### Prepare a task before you disconnect

The following can delay or end a task while you're away, or keep Claude Desktop from reconnecting to it:

* **Desktop updates**: update Desktop before you start a long task, because it can't always reconnect to a task that was running when it updated
* **Worktrees**: start the session without a [worktree](/docs/en/desktop#run-a-session-in-its-own-worktree), because edits in a worktree can fail while Desktop is disconnected
* **Folder restrictions**: if your organization restricts which folders sessions may use, keep Desktop connected, because Claude can otherwise fail to edit or read files
* **Workflows**: keep Desktop connected if the task starts a [workflow](/docs/en/workflows), because a new workflow can fail while Desktop is disconnected
* **Login nodes**: if your **SSH host** leads to several machines, such as a cluster's login nodes, save one machine's hostname instead, so Desktop reconnects to the machine running the task
* **[Connectors](/docs/en/desktop#connect-external-tools)**: keep Desktop connected if the task calls a connector, because connector calls usually go through Desktop and can fail while Desktop is disconnected

### Continue a task when you come back

To continue a task that you left running, open the task's SSH session in Claude Desktop.

If the task stopped before it finished, for example with `Claude Code on <host> stopped when its sign-in ended`, select **Try again** or send a message. If the session shows `Claude can’t edit files`, start a new session.

## Next steps

* [Troubleshoot SSH sessions](/docs/en/desktop-ssh-troubleshooting): look up what Desktop shows if a connection fails or a task stops
* [Manage SSH sessions for your organization](/docs/en/desktop-ssh-admin): restrict which SSH hosts people in your organization can connect to