# Manage SSH sessions for your organization
Source: https://code.claude.com/docs/en/desktop-ssh-admin

Restrict which hosts Claude Desktop connects to over SSH, give your team saved SSH connections, and review what Desktop installs and runs on a remote machine.

To control Claude Desktop's [SSH sessions](/docs/en/desktop-ssh), which run Claude Code on a remote machine, use Claude Code's [managed settings](/docs/en/managed-settings).

Deploy managed settings on users' computers to [limit where sessions run](#limit-where-sessions-run). To [enforce hooks](#enforce-hooks-in-ssh-sessions), deploy managed settings on the remote machine.

> [!NOTE]
>
> This page's steps for users' computers are for users who sign in to Desktop with a Claude account. With a [third-party provider](/docs/en/third-party-integrations), SSH sessions are off by default, and setting the `sshHostAllowlist` key can turn them on. Read the [third-party SSH guide](https://claude.com/docs/third-party/claude-desktop/ssh-remote-sessions) before you deploy any settings key.

## Limit where Claude Desktop runs sessions

To control where Claude Desktop runs Claude Code sessions, deploy one or both of these [managed settings](#where-the-settings-go) keys to each user's computer:

* **Limit SSH sessions to approved hosts**: the [`sshHostAllowlist`](/docs/en/settings-reference#sshhostallowlist) key
* **Turn off local sessions**: the [`disableDesktopLocalSessions`](/docs/en/settings-reference#disabledesktoplocalsessions) key

### Where to put SSH settings

To apply the `sshConfigs`, `sshHostAllowlist`, and `disableDesktopLocalSessions` settings keys, put them in Claude Code's [managed settings](/docs/en/managed-settings#where-each-mechanism-stores-the-policy) on each user's computer. Use Claude Code's mobile device management (MDM) policy if the computer has one. That policy is the `com.anthropic.claudecode` managed preferences domain on macOS, and the `HKLM\SOFTWARE\Policies\ClaudeCode` registry key on Windows.

If the computer has no MDM policy for Claude Code, use the managed settings file, such as `/Library/Application Support/ClaudeCode/managed-settings.json` on macOS.

The following setups affect where to set the keys:

* **An MDM policy and a file on one computer**: if you set any [policy key](/docs/en/managed-settings#how-claude-code-combines-managed-sources) in the MDM policy, Claude Desktop by default ignores the SSH settings keys in the managed settings file, so set them in the policy
* **Server-managed settings**: if you deliver [server-managed settings](/docs/en/server-managed-settings), set the keys there and on each computer
* **Desktop's device management policy**: keep the keys out of Desktop's [device management policy](/docs/en/desktop#device-management-policies), which is separate from Claude Code's MDM policy. With a Claude account, Desktop ignores them there.

### Give your team saved SSH connections

To give every user a saved SSH connection, add an entry to the `sshConfigs` key in [managed settings](#where-the-settings-go).

The following example adds one connection:

```json managed-settings.json theme={null}
{
  "sshConfigs": [
    {
      "id": "shared-dev-vm",
      "name": "Shared Dev VM",
      "sshHost": "dev.example.com"
    }
  ]
}
```

If you add a `user@` prefix to the `sshHost` value, Claude Desktop logs in as that username. Otherwise, Desktop logs in as the host's `User` value in each user's `~/.ssh/config`, or else as their local username.

Deploying connections doesn't limit users to them, because users can add `sshConfigs` entries to their `~/.claude/settings.json` file. To limit which hosts Desktop connects to, [restrict hosts](#restrict-hosts-or-turn-ssh-sessions-off).

### Restrict hosts, or turn SSH sessions off

To limit Claude Desktop's SSH sessions to approved hosts, list hostname patterns in the `sshHostAllowlist` key of your [managed settings](#where-the-settings-go). Desktop then refuses to connect to a host if the `hostname` that `ssh -G` prints for it matches no pattern. The [jump hosts](#allow-jump-hosts) that Desktop checks have to match a pattern too.

The following example allows `devboxes.example.com`, its subdomains, and the host `bastion.example.com`:

```json managed-settings.json theme={null}
{
  "sshHostAllowlist": ["*.devboxes.example.com", "bastion.example.com"]
}
```

To turn SSH sessions off, set the `sshHostAllowlist` key to an empty array, `[]`, in every [managed source](/docs/en/managed-settings#how-claude-code-combines-managed-sources).

> [!WARNING]
>
> If you set the list only in server-managed settings, Desktop can allow any host while it doesn't have your organization's settings, so set the same list on each computer. See [Which SSH host allowlists apply](/docs/en/desktop#which-ssh-host-allowlists-apply).

The list governs which hosts Desktop connects to, not network egress. Pair it with your organization's network or zero-trust controls if you need a hard boundary.

Users can still reach another host, for example in these ways:

* **Other Claude Code surfaces**: the Claude Code CLI and IDE extensions don't read the key
* **Commands in a session**: the key doesn't restrict `ssh` commands that Claude runs through the Bash tool
* **A `ProxyCommand` setting**: when you allow a name, you allow whatever the `ProxyCommand` setting in the `Host` entry for that name in a user's SSH config connects to

### Allow jump hosts

If a session on Claude Desktop v3.1623.0 or later fails because a jump host isn't in `sshHostAllowlist`, the `SSH host` in the session's error details is the hostname to add:

```text theme={null}
SSH host "bastion.example.com" is not allowed by your organization's managed settings. It is a jump host on the way to "devbox".
```

Add that hostname, `bastion.example.com` in this example, to `sshHostAllowlist` in every [managed source](/docs/en/managed-settings#how-claude-code-combines-managed-sources) where you set a list. If more than one jump host is missing, the error names one at a time. Then have users quit and reopen Desktop.

> [!WARNING]
>
> An entry can't be limited to jump-host use, so users can also start a session on any host that you list. List only jump hosts that you'd also let users run sessions on.

### Turn off local sessions

Local sessions run Claude Code on the user's computer. To turn them off, set the `disableDesktopLocalSessions` key to the JSON Boolean `true` in [managed settings](#where-the-settings-go). Claude Desktop then also refuses an SSH connection back to the user's computer. The key requires Claude Desktop v1.37937.0 or later.

The following example turns off local sessions, adds one connection, and limits SSH sessions to that connection's host:

```json managed-settings.json theme={null}
{
  "disableDesktopLocalSessions": true,
  "sshConfigs": [
    {
      "id": "shared-dev-vm",
      "name": "Shared Dev VM",
      "sshHost": "dev.example.com"
    }
  ],
  "sshHostAllowlist": ["dev.example.com"]
}
```

The `disableDesktopLocalSessions` key doesn't affect the following:

* **The CLI**: the `disableDesktopLocalSessions` key doesn't stop a user from running the Claude Code CLI on their own computer
* **Cowork**: the key doesn't apply to [Cowork](https://claude.com/docs/cowork/overview) sessions or Cowork scheduled tasks
* **Cloud sessions**: to turn them off, use the **Cloud sessions** setting under [Admin console controls](/docs/en/desktop#admin-console-controls)

### Check that your SSH settings applied

To check that your SSH settings keys applied, look for their effect in Claude Desktop's environment selector on a computer that you [deployed them](#where-the-settings-go) to:

**1. Open the environment selector**

Restart Desktop, then open the [environment selector](/docs/en/desktop#start-a-session) in the **Code** tab.

**2. Look at what the selector shows**

Applied settings have these effects:

* **A deployed SSH connection**: its name appears under **SSH** or **Other machines**. If it doesn't, open the **SSH**, **More**, or `Show <count> more` row.
* **`disableDesktopLocalSessions` set to `true`**: the computer that you're testing is grayed out or isn't listed
* **`sshHostAllowlist` set to `[]`**: no saved connection is listed, and **Add SSH connection** is gone

**3. Try a host that isn't on your SSH host allowlist**

If you deployed a non-empty allowlist, [add an SSH connection](/docs/en/desktop-ssh#connect-to-a-remote-machine-and-start-a-session) with a hostname that isn't on it, such as `other.example.com`, and select **Test connection**. If the allowlist applied, you see `Connection failed: Blocked by policy`.

If a settings key didn't apply, check [where you put it](#where-the-settings-go). For a managed settings file, check that it's valid JSON and that each user's account can read it.

## Review what Claude Desktop installs and runs on a remote machine

By default, Claude Desktop installs Claude Code and a helper program (`server` on Linux and macOS) in `~/.claude/remote/` for each user that it logs in as on the remote machine. Both run as that user, and installing and starting them takes no `sudo`.

### Files, processes, ports, and SSH user account on a remote machine

On Linux or macOS, a Claude Desktop SSH session uses paths in the home directory of the user that Desktop logs in as, including the following:

| Path | Contents |
| - | - |
| `~/.claude/remote/srv/` | The helper program, `server`, in one folder per version |
| `~/.claude/remote/ccd-cli/` | Claude Code, in one file per version |
| `~/.claude/remote/run/` | The helper's socket and log, and the token that Desktop presents to the helper |
| `~/.claude/remote/plugins/` | [Plugins, skills, and MCP server values that Claude Desktop copies](#plugins-and-skills-that-desktop-copies) |
| `~/.claude/uploads/` | Message attachments |
| `~/.claude/` and `~/.claude.json` | Claude Code's data, such as session transcripts |

Claude Code and the programs that it starts can write elsewhere too, for example to `~/.ccd/t/` for temporary files.

The user account, ports, socket, and sign-in work as follows:

* **User**: on the remote machine, review the rights of the user that Desktop logs in as, its `sudo` rules included
* **Ports**: the helper listens on no network port, but Claude Code and the programs that it starts can
* **Socket**: Desktop reaches the helper through the user's SSH connection, over the Unix socket `rpc.sock` under `~/.claude/remote/run/`. Apart from root, other users on a Linux or macOS machine can't connect to that socket, because it has mode 600 and its folder has mode 700.
* **Sign-in**: unless your organization runs Desktop on a [third-party provider](/docs/en/third-party-integrations), Desktop signs Claude Code in on the remote machine for the person who uses Desktop. See [Claude Code sign-in length and offboarding for SSH sessions](#ssh-sign-in-length-and-offboarding).

#### When Claude Desktop's processes on a remote machine stop

On a Linux or macOS remote machine, Claude Code and the Desktop helper process that it runs under can keep running after Desktop disconnects or quits. If Desktop doesn't connect for 30 days, the helper stops and ends every Claude Code process under it.

The processes can end sooner, for example:

* **At logout**: on a Linux remote machine, if systemd-logind's `KillUserProcesses` setting is `yes` and applies to the user, that user's processes end when the SSH connection closes. To keep tasks running there, exempt the user, for example with the `KillExcludeUsers` setting.
* **After a time that you set**: on a Linux remote machine, you can [limit how long the processes run with no connection](https://claude.com/docs/third-party/claude-desktop/ssh-disconnects#limit-how-long-engines-run-with-no-connection). The linked guide is for third-party providers, but the limit applies with a Claude account too.
* **When the user archives a session**: a session's Claude Code process keeps running after its task is done. To end it, have the user [archive the session](/docs/en/desktop#archive-a-session) while Desktop is connected to the remote machine.
* **When you remove the machine from your [`sshHostAllowlist`](#restrict-hosts-or-turn-ssh-sessions-off)**: Claude Desktop v3.6556.0 or later tries to end the user's sessions there, if it's still connected to the machine when it reads the new list. Desktop can take half an hour or more to read a change.

To stop sessions that keep running, [end any processes that are left on the machine](#remove-desktops-helper-and-claude-code-for-one-user).

#### Remove programs that Claude Desktop installed for one user

To remove Claude Code and Desktop's helper (the `server` process) from a Linux or macOS remote machine for one user, follow these steps:

**1. Quit Desktop**

Quit Desktop on each computer that the user connects from. Desktop installs both programs again the next time it connects, and it can reconnect on its own.

**2. List Claude Code and helper processes**

Log in to the remote machine as that user, and run `pgrep -fl "$HOME/.claude/remote/"`. To find each Claude Code process in the output, look for a path under `ccd-cli/` on macOS, or a version such as `2.1.321-3fb3e65` on Linux.

**3. End Claude Code first**

Run `kill` with the PID of each Claude Code process, and rerun the `pgrep` command until the output shows no Claude Code process. If you end a `server` process first, a command that Claude Code is running can keep running.

**4. End the helper**

Run `kill` with the PID of each `server` process.

**5. End programs that Claude Code left in the background**

Programs that Claude Code left in the background aren't in the `pgrep` output. Look for them with `ps -u "$(id -un)" -f`, and end any that you recognize as started by Claude Code.

**6. Delete the installed files**

Delete `~/.claude/remote/`. To remove Claude Code's data in `~/.claude/` too, see [Remove configuration files](/docs/en/setup#remove-configuration-files).

### Claude Code sign-in length and offboarding for SSH sessions

With a Claude account, Claude Desktop can sign Claude Code in on a remote machine for up to 30 days, or [your organization's session length](#shorten-the-session-length) if that is shorter. An SSH session can also run on the separate sign-in of Desktop's Code tab, which lasts up to 30 days whatever your organization's session length.

Not every plan and organization gets the sign-in for remote machines, and you can't list which members have it, so plan for each sign-in to last up to 30 days. No setting turns off only the Claude Code sign-in for remote machines. Each member can log out of their own sign-ins at claude.ai under **Settings > Account**, where Desktop's are named **Claude desktop app**.

> [!WARNING]
>
> The sign-in's credential is held on the remote machine, so whoever administers the machine, or shares the user's login there, can read it. Give each person their own account on the remote machine.

#### Shorten your organization's session length for sign-ins

To shorten your organization's session length, set **Shortened session length** under **Security** in [**Organization settings > Organization and access**](https://claude.ai/admin-settings/organization), though that doesn't shorten the sign-in of Desktop's Code tab. The setting caps new sign-ins, so it may leave one already made at its full length. To end a sign-in that is already made, [sign the member out](#end-a-members-sign-ins).

#### End a member's sign-ins

To end all of a member's sign-ins to your organization, including those on remote machines, use one of these actions:

* **Sign the member out**: at claude.ai under [**Organization settings > Members**](https://claude.ai/admin-settings/members), open their row's menu and select **Sign out everywhere**. They stay a member.
* **Remove the member**: to offboard someone, remove them on the **Members** page
* **Remove the member through SCIM**: if your identity provider manages membership through [SCIM](https://claude.com/resources/tutorials/claude-enterprise-administrator-guide), remove them there instead. Delete or deactivate them, or take them out of every group mapped to a role.

A removed member's sign-ins normally end within a few minutes. With SCIM, the few minutes start once your identity provider has sent the change.

After the removal, check on the **Members** page that the member is gone. If their email address was changed in your identity provider earlier, look for the earlier address too.

To finish offboarding a member who is still listed, follow these steps:

1. Select **Sign out everywhere** in their row's menu to end their sign-ins.
2. If you use SCIM, have an Owner select **Check for updates** under **Directory sync** on the **Members** page, then **Sync** in the dialog.
3. Check the **Members** page again, after any sync finishes. If they're still listed, [contact Anthropic support](https://support.claude.com/en/articles/9015913-how-to-get-support).

### Plugins, skills, and MCP server values that Claude Desktop copies

Claude Desktop copies most of the user's enabled [user-scope](/docs/en/plugins/install#choose-an-install-scope) plugins, and most of their [Claude account's enabled plugins and skills](/docs/en/desktop-ssh#plugins-connectors-and-mcp-servers-from-desktop), to `~/.claude/remote/plugins/` on the remote machine. Desktop doesn't redact the copies, so it also copies any secret in those files, including a plugin's `.mcp.json` file.

Desktop also sends each MCP server's arguments, and its environment variables that start with `MCP_`, from [`claude_desktop_config.json`](/docs/en/desktop-ssh#plugins-connectors-and-mcp-servers-from-desktop) to the remote machine unchanged. Keep secrets out of them unless you trust the remote machine with those secrets.

### Agent, port, and X11 forwarding

On its connection to the remote machine, Claude Desktop leaves the `ForwardAgent`, `ForwardX11`, `LocalForward`, `RemoteForward`, `DynamicForward`, `Tunnel`, and `GSSAPIDelegateCredentials` settings off, whatever the user's SSH config sets. Claude Desktop v4.16336.0 or later also leaves them off in the [terminal](/docs/en/desktop#run-commands-in-the-terminal) and for [commands that start with `!`](/docs/en/interactive-mode#shell-mode-with-prefix).

The cases where some or all forwarding follows the user's SSH config include:

* **A jump host**: at the machine that the connection passes through, Desktop follows the `GSSAPIDelegateCredentials` setting. Remove it for the jump host unless you want it there.
* **A `ProxyCommand` that runs `ssh`**: that `ssh` can forward what the user's SSH config sets for the host that it signs in to. If you don't want that, remove the settings for that host.
* **A shared connection, which is `ControlMaster` with `ControlPath`**: on macOS or Linux, a terminal or `!` command that joins the user's shared `ssh` connection keeps what that connection forwards. To end that forwarding, remove the settings that turn it on for that connection's host from the SSH config on the user's computer. Then run `ssh -O exit <host>`, which closes the shared connection and everything that uses it.

### See who connected

To find out who connected to a remote machine, read the SSH server's log on that machine, where a login from Claude Desktop looks like one from a terminal.

While a task still runs on a machine that refuses the user's key, Desktop keeps trying to log in. Each try is a failed login in the server's log.

If the SSH server's log shows connections that close before any login, they can be Desktop's tests of the SSH port. Desktop opens a connection to the port and closes it without sending anything.

### Record which files a session reads or writes

To record which files a session reads or writes, audit file access on the remote machine itself, for example with `auditd` on Linux. The SSH server's SFTP log misses files that don't go through the server's SFTP service, for example:

* Files that Claude Code reads and edits directly on the machine
* Some files that Claude Desktop reads, saves, and transfers

File access outside the server's SFTP service bypasses `Subsystem sftp` options, such as `-R` for read-only access.

### Windows remote machines

On a Windows remote machine, use Microsoft's OpenSSH Server. The shell that the SSH server starts can be `cmd.exe`, Windows PowerShell 5.1, or Git Bash.

Claude Code and the [helper program](#what-claude-desktop-puts-on-a-remote-machine) that Claude Desktop installs with it by default work differently than on a Linux or macOS remote machine, including in these areas:

| Area | On a Windows remote machine |
| - | - |
| Sandbox | Claude Code runs on native Windows, where it runs commands [unsandboxed](/docs/en/sandboxing) |
| Tasks while Desktop is disconnected | A task keeps running with Microsoft's OpenSSH Server 9.5, and with any other SSH server that lets a program outlive the connection that started it |
| Leftover processes to check for | After a session ends, check the machine for programs that Claude Code started, because they can keep running. The helper in `~/.claude/remote/` doesn't stop on its own. |

## Refuse SSH sessions that don't load server-managed settings

To refuse SSH sessions that don't load your [server-managed settings](/docs/en/server-managed-settings), set two keys in the [managed settings](/docs/en/managed-settings#where-each-mechanism-stores-the-policy) on each remote machine. Use the machine's Claude Code MDM policy if it has one, or else its managed settings file. If you're adding the machine's first managed settings, see [how they affect limits from Desktop's own policies](#enforce-hooks-in-ssh-sessions).

The keys refuse a session in these cases:

* **Claude Code can't fetch your settings**: set [`forceRemoteSettingsRefresh`](/docs/en/settings-reference#forceremotesettingsrefresh) to `true`. If the machine needs a proxy, [set it up for Claude Code](/docs/en/network-config) first, or no session can start there.
* **The session uses another provider, such as Amazon Bedrock**: set [`allowedProviders`](/docs/en/settings-reference#allowedproviders) to `["anthropic"]`, because these sessions don't fetch your settings

The keys also apply when someone runs Claude Code in a terminal on that machine. Sessions can still start if they use [credentials that don't fetch your settings](/docs/en/server-managed-settings#platform-availability).

## Enforce hooks in SSH sessions

Set [hook](/docs/en/hooks) policy for SSH sessions in [managed settings](/docs/en/managed-settings#where-each-mechanism-stores-the-policy) on the remote machine, not on users' computers, because Claude Code in an SSH session reads that machine's managed settings.

The following conditions change which managed settings Claude Code applies on a remote machine and which limits from [Claude Desktop's own policies](/docs/en/desktop#device-management-policies) apply there, and one machine can meet both:

* **[Server-managed settings](/docs/en/server-managed-settings), or an [MDM policy](/docs/en/managed-settings#where-each-mechanism-stores-the-policy) for Claude Code on the machine**: by default, Claude Code [selects one managed source by rank](/docs/en/managed-settings#how-claude-code-combines-managed-sources) and ignores most keys in lower-ranked sources.

  To make Claude Code apply every managed source, set [`managedSourcesBehavior`](/docs/en/settings-reference#managedsourcesbehavior) to `"merge"` in the highest-ranked source that you deploy. If the machine has an MDM policy, set the key there too, because a session can run without your server-managed settings. [Compose every managed source](/docs/en/managed-settings#compose-every-managed-source) says when merging is safe.
* **The machine itself has no managed settings file or MDM policy yet**: to keep Desktop's limits in effect, set the [`parentSettingsBehavior`](/docs/en/settings-reference#parentsettingsbehavior) key to `"merge"` in the managed settings that you add to the machine. Without that setting, limits that come from [Desktop's own policies](/docs/en/desktop#device-management-policies) can stop applying in Claude Code.

  If you also deliver server-managed settings, Claude Code reads the `parentSettingsBehavior` key from them alone in sessions that they govern. To have Desktop's limits apply in those sessions too, follow [Let an embedding host add policy](/docs/en/managed-settings#let-an-embedding-host-add-policy), which says what else the key lets through.

### Restrict hooks

To run only the hooks that your organization deploys, set the [`allowManagedHooksOnly`](/docs/en/settings-reference#allowmanagedhooksonly) key to `true` in managed settings on the remote machine. Then start a new session.

### Define a plugin's hook that blocks actions on a remote machine

For a plugin's hook to block actions in SSH sessions, define it in managed settings on each remote machine, because Claude Desktop [omits some plugins' hooks](/docs/en/desktop-ssh-troubleshooting#plugin-hooks-in-ssh-sessions) when copying plugins there.

> [!WARNING]
>
> None of the following steps makes the hook tamper-proof. It runs under each user's own login, so a user can get around it, and so can Claude where it's allowed to change that user's files. For a limit that users can't lift, use the machine's own accounts and permissions.

To copy a plugin's hook into managed settings and test it, follow these steps:

**1. Copy the scripts and the hook**

Copy the scripts that the hook runs, and the files that they read, from the plugin to a folder on the remote machine. Copy the hook from the plugin's `hooks/hooks.json` file.

**2. Set permissions on the scripts' folder**

For every user that the hook applies to, grant permission to read the folder and run the scripts. Let only an administrator write to the folder, its contents, or its parent folders.

**3. Install programs and use their full paths**

Install the programs that the scripts call, such as `python3` or `jq`. Name each program by its full path, outside users' folders, in the scripts, in their first lines, and in the hook's command.

**4. Move secrets to a file**

Take each secret, such as a token, out of the scripts and the hook, which other users of the machine can read. Have the script read it from a file that only the people that the hook applies to can read.

Claude runs as those people, so it can read that file too: use a secret that you're willing to give them and Claude.

**5. Replace the plugin's path and option variables**

Replace the plugin's [variables](/docs/en/plugins/components#environment-quoting-and-matching-mcp-tools) in the scripts and your copy of the hook, because a hook in settings doesn't get them:

* **`CLAUDE_PLUGIN_ROOT`**: use the new folder's path
* **`CLAUDE_PLUGIN_OPTION_<KEY>`, or `${user_config.<key>}` in the hook**: use that option's value, unless it is a secret. For a secret option, take each argument that contains it out of the hook, and have the script read it from its file.

**6. Replace the plugin's data folder**

In the hook, take out each argument that contains `${CLAUDE_PLUGIN_DATA}`. Have the script create a folder in `$HOME` and use it in place of the variable or that argument. Don't let the hook's decision rest on files in that folder, because users can change them.

**7. Check how the managed settings combine**

Choose the managed settings file or Claude Code MDM policy for the hook, and confirm in [Enforce hooks in SSH sessions](#enforce-hooks-in-ssh-sessions) that Claude Code applies it.

Don't define the hook in [server-managed settings](/docs/en/server-managed-settings), because they also apply on computers that lack its scripts.

**8. Add the hook to managed settings**

Add the hook to your chosen managed settings file or policy on the machine, and make sure that everyone the hook applies to can read the file.

The following example is for a Linux machine that had no managed settings before, so it also sets [`parentSettingsBehavior`](#enforce-hooks-in-ssh-sessions):

```json /etc/claude-code/managed-settings.json theme={null}
{
  "parentSettingsBehavior": "merge",
  "hooks": {
    "PreToolUse": [
      {
        "matcher": "Bash",
        "hooks": [
          {
            "type": "command",
            "command": "/opt/claude-hooks/scripts/guard.sh"
          }
        ]
      }
    ]
  }
}
```

If the machine already has managed settings, merge only the `hooks` block into them.

**9. Add a test word to your script's message**

To tell the new hook from the plugin's, add a word to the message that the copied script blocks with.

**10. Test the hook**

Start a new SSH session in Claude Desktop as a user that the hook applies to, and try a harmless action that the hook should block. The test passes if the action is blocked with your word in the message. Then take the word out of the script.

If the test fails, recheck the variables, the programs, and the folder's permissions, or see [Hook not firing](/docs/en/hooks-guide#hook-not-firing).

**11. Block the action when the hook fails**

To block the action when the hook itself fails, add `"onFailure": "block"` beside `"command"`, and [test the setting](/docs/en/hooks#block-the-action-when-a-hook-fails).

If you later start to deliver server-managed settings or a Claude Code MDM policy, go through the **Check how the managed settings combine** step and test the hook again.

## Let users create a machine from a command

To let users create a remote machine with your command-line tool and connect to it from Claude Desktop, add an [`sshHostCommands`](/docs/en/settings-reference#sshhostcommands) entry.

For an entry named `Dev box`, users see **Create Dev box** under **SSH** or **Other machines** in the [environment selector](/docs/en/desktop#start-a-session). When a user selects **Create Dev box**, Desktop runs your command on the user's computer, saves an SSH connection to the host that the command prints, and connects. The item doesn't appear while [local sessions](#turn-off-local-sessions) are off, and it needs the version and account that the [settings reference](/docs/en/settings-reference#sshhostcommands) lists.

> [!WARNING]
>
> Desktop doesn't stop or delete machines. Each machine keeps running, and can keep costing money, until someone deletes it with your tool. A machine also remains if your command made it and Desktop didn't save its host.

### Write a command that creates a remote machine

To let users create a remote machine from Claude Desktop, set `command` in an `sshHostCommands` entry to the program and arguments that create the machine and [print its host](#output-that-desktop-reads-from-a-command).

How you name the program depends on the platform:

| To use | macOS and Linux | Windows |
| - | - | - |
| A program | A name on the `PATH` that the user's login shell exports, or an absolute path | The absolute path of an `.exe`, `.cmd`, or `.bat` file, from the drive letter. In JSON, write each backslash twice, or write `/`. |
| Shell syntax, such as pipes, variables, or quoted arguments | Put it in an executable script with a shebang (`#!`) line, and set `command` to its absolute path | Put it in a `.cmd` or `.bat` file, which Desktop runs through `cmd.exe` |

Write the command to fit Desktop's limits on path quoting, terminal input, and run time:

* **A path with a space**: put the path in single quotes. Quotes, single or double, require Claude Desktop v4.16336.0 or later, and work only around the program's path.
* **No terminal**: Desktop starts the program without a terminal or input. If the program needs users to sign in, have them sign in from a terminal first.
* **Time limit**: Desktop stops the program after 10 minutes

To try an entry before you distribute it, add it to `~/.claude/settings.json` on your computer (`%USERPROFILE%\.claude\settings.json` on Windows).

The following example, for macOS and Linux, adds an `sshHostCommands` entry named Dev box. The command `acme-dev create` stands for your tool, and `~/project` is the folder that Desktop selects on each machine that the command makes:

```json ~/.claude/settings.json theme={null}
{
  "sshHostCommands": [
    {
      "id": "devbox",
      "name": "Dev box",
      "command": "acme-dev create",
      "startDirectory": "~/project"
    }
  ]
}
```

#### Output that Claude Desktop reads from an `sshHostCommands` command

The command in your `sshHostCommands` entry must print the host to connect to on standard output in one of these formats, print nothing else there, and exit with code 0:

* **One line**: `host` or `user@host`, written like the `ssh_host` parameter in [an SSH link](#share-links-that-open-an-ssh-session)
* **One JSON object**: a required `sshHost` and an optional numeric `sshPort`, such as `{"sshHost": "dev@devbox-1234.example.com", "sshPort": 2222}`. Add `startDirectory` to replace the `startDirectory` in your `sshHostCommands` entry.

### Host keys and reused host names

Keep host key checking on for the hosts that your `sshHostCommands` command makes, and keep a `known_hosts` file for them. If `StrictHostKeyChecking` is `no` or `accept-new` and nothing records the key, users can connect to a different machine without a warning when your tool reuses a host name.

> [!WARNING]
>
> Claude Desktop can connect on its own, with nobody at the computer, to a machine that a command made. If your tool gives an old host name to a new machine, a message that a user sent while the host was unreachable can go to that new machine. Have users [stop using a machine](#stop-using-a-machine) before your tool deletes it.

### Stop using a machine

Before you delete a machine that an [`sshHostCommands`](/docs/en/settings-reference#sshhostcommands) entry created, have users follow these steps to stop Claude Desktop from connecting to it automatically:

**1. Archive the machine's sessions**

In the sidebar, [archive each session](/docs/en/desktop#archive-a-session) whose [details panel](/docs/en/desktop#see-session-details) shows the machine's host. Leave those sessions archived.

**2. Replace the machine or remove its sshHostCommands entry**

If this is the newest machine that the `sshHostCommands` entry created, Desktop keeps it as that entry's SSH connection, so do one of the following:

* Create another machine
* Remove the `sshHostCommands` entry. If an administrator deployed it, ask that administrator to remove it.

**3. Delete remaining connections to the machine**

Delete any remaining SSH connection to the machine in Desktop, or remove the connection's [`sshConfigs`](/docs/en/settings-reference#sshconfigs) entry.

**4. Restart Desktop**

Quit and reopen Desktop, which closes its connection to the machine.

After you remove an `sshHostCommands` entry or change its `id`, the sessions on its machines remain, so Desktop can still connect to those machines. Each user still has to archive their own sessions.

### Deploy `sshHostCommands` to your team

To deploy [`sshHostCommands`](/docs/en/settings-reference#sshhostcommands) to your team, set the key in Claude Code's mobile device management (MDM) policy or managed settings file [on each computer](#where-the-settings-go). Claude Desktop ignores the key in server-managed settings.

Before you deploy, set the path of the program that your `sshHostCommands` entry runs and check these settings keys:

* **Program path**: use the program's full path in the entry's `command` field. Deploy one entry to Windows computers and another to macOS and Linux computers.
* **`sshHostAllowlist`**: if you set this key, add a pattern that matches the hostname of every machine that your entry's command creates. To find that hostname, run `ssh -G <host>` on a user's computer, where `<host>` is a host that your command prints, and read the `hostname` line. Before Claude Desktop v18.35363.0, also add a pattern that matches the host that your command prints, without `user@`.
* **[`strictPluginOnlyCustomization`](/docs/en/settings-reference#strictpluginonlycustomization)**: to allow only your entries and turn off users' own, set this key to `["hooks"]`, or add `"hooks"` to the array if you already set the key. It can also stop Claude Code hooks from user, project, and local settings, [depending on your other managed sources](/docs/en/managed-settings#how-claude-code-combines-managed-sources).
* **`disableAllHooks`**: if you disable hooks with this key, you turn off your `sshHostCommands` entries too

After you deploy, [check the environment selector](#check-that-your-settings-applied) on a test computer. You see one of these results under **SSH** or **Other machines**:

* **An item named after your entry, such as Create Dev box**: users can select it to create a machine and connect
* **A gray item**: hover over it to see the reason
* **No item**: check [where you put the key](#where-the-settings-go), that [local sessions are on](#turn-off-local-sessions), and that `sshHostAllowlist` isn't empty. Also check that the test computer meets the version and account requirements listed for [`sshHostCommands`](/docs/en/settings-reference#sshhostcommands) in the settings reference.

## Share links that open an SSH session

To open Claude Desktop's page for starting a new session on an SSH host, set `ssh_host` to that host in a `claude://code/new` link. SSH links require Claude Desktop v2.110.0 or later.

The following link names the host `build.example.com`, port 2222, and the folder `/srv/payments`, and prefills a prompt:

```text theme={null}
claude://code/new?ssh_host=build.example.com&ssh_port=2222&ssh_folder=/srv/payments&q=Investigate%20the%20failed%20deploy
```

An SSH link takes these parameters, of which only `ssh_host` is required:

| Parameter | Value |
| - | - |
| `ssh_host` | `host` or `user@host`, written as in the **SSH host** field. In a link for several users, omit the username so each user logs in under their own account. An alias from `~/.ssh/config` works only for users who have that entry. |
| `ssh_port` | A port number from 1 to 65535 |
| `ssh_folder` | A folder on the remote machine. Start it with `/` or `~/`, or use `~`. |
| `q` | URL-encoded text for the prompt box |

Anyone can write a link, so Desktop limits what a link does:

* **Confirmation**: Desktop asks the user to confirm before it selects the connection
* **The prompt**: Desktop fills in the prompt, in place of any text that the user hasn't sent, and doesn't send the prompt
* **Special characters in the prompt**: a leading `!` and an `@` file mention are plain text there. A leading `/` can still make the prompt a command, which runs only if the user sends it.
* **SSH host allowlist**: a link doesn't bypass the [`sshHostAllowlist`](#restrict-which-ssh-hosts-users-can-connect-to) key, which Desktop checks when it connects

Tell users who open your links to check the host and folder before they confirm, and the prompt and the selected environment before they send.

## Related resources

* [SSH sessions in Claude Desktop](/docs/en/desktop-ssh)
* [Troubleshoot SSH sessions](/docs/en/desktop-ssh-troubleshooting)
* [Managed settings](/docs/en/managed-settings)