# Troubleshoot SSH sessions in Claude Desktop
Source: https://code.claude.com/docs/en/desktop-ssh-troubleshooting

Fix SSH connections that fail and SSH sessions that stop in Claude Desktop. Find the message that Desktop shows, then follow the steps for it.

If an [SSH session](/docs/en/desktop-ssh) in Claude Desktop fails to connect or stops, follow any instructions that you see in the message. If you see no instructions, or the message appears again, [look up what it means](#find-your-message).

> [!NOTE]
>
> If you see `Blocked by policy` or a message about your organization's settings, send your organization's administrator the message and a link to [SSH for administrators](/docs/en/desktop-ssh-admin).
>
> If your organization runs Desktop on a third-party provider, such as Amazon Bedrock, some causes and steps differ, so also see the [third-party SSH guide](https://claude.com/docs/third-party/claude-desktop/ssh-remote-sessions).

## Find your message

To find your message's section, search this page for the error's title or the short reason after `Connection failed:`. If your message names a host, replace that name with `<host>` in your search.

If no section matches, start with one of the following:

* **An error titled `Couldn’t connect to <host>`**: if the error mentions a host key, see [Changed or untrusted host key](#changed-or-untrusted-host-key). Otherwise, [try the connection in a terminal](#try-an-ssh-connection-in-a-terminal).
* **`Connection failed:` with a short reason, or only `Connection failed`**: [try the connection in a terminal](#try-an-ssh-connection-in-a-terminal)
* **A session stopped**: see [Stopped sessions](#stopped-sessions)

## Connection failures

To read the full error after a connection fails, select **View details** on the error card, or open **Technical details** under the **Test connection** button.

### No answer from the remote machine, or an unknown host name

These messages mean that your computer couldn't open an SSH connection to the remote machine:

* `Host did not respond`, or `<host> didn’t respond in time`
* `Host unreachable`, or `Couldn’t reach <host>`
* `Host name not found`, or `Couldn’t find <host>`
* `Connection refused`, or `The connection to <host> was refused`
* `Connection timed out`, `Network error`, `SSH handshake failed`, or `Host closed the connection`

If the machine takes more than 30 seconds to respond, or you reach it through a [jump host or a `ProxyCommand`](/docs/en/desktop-ssh#use-your-ssh-configuration), see [Timeouts and jump host failures](#timeout-through-a-jump-host). Otherwise, or if you still see the message, [try the connection in a terminal](#try-an-ssh-connection-in-a-terminal).

### Try an SSH connection in a terminal

To see whether a connection also fails outside Claude Desktop, run `ssh` in a terminal on your computer. On Windows, use PowerShell, because Desktop doesn't use the `ssh` in Git Bash or WSL.

If you see an `ssh` command under **View details** in the error, run that command.

Otherwise, build the command from the connection's settings:

**1. Open the connection's settings**

Open the [environment selector](/docs/en/desktop#start-a-session), hover over the connection under **SSH** or **Other machines**, and click the gear icon. If you see **Edit connection…**, select it.

**2. Run ssh with your values**

Run `ssh -v` with `-i` and the **SSH key (optional)** value, `-p` and the **SSH port** value, then the **SSH host** value, as in this example:

```bash theme={null}
ssh -v -i ~/.ssh/id_ed25519 -p 2222 devbox
```

If the key or port field is empty, omit `-i` or `-p`.

The `ssh` command has one of the following results:

* **`ssh` connects**: check whether you use one of the [SSH setups that work in a terminal but not in Claude Desktop](#connections-that-work-in-a-terminal-only)
* **`ssh` asks or warns about the host key**: [check the host key](#check-the-host-key-from-a-terminal) before you answer
* **`ssh` isn't found in PowerShell**: follow the step that installs Microsoft's OpenSSH client under [`ProxyJump`, Kerberos, and host key check messages on Windows](#proxyjump-certificates-and-kerberos-on-windows)
* **`ssh` fails too**: send the output to the remote machine's administrator or your network administrator

### Refused login

These messages mean that the remote machine refused your login:

* **`SSH key not accepted`, or `Check your username and SSH key for <host>`**: in the [connection's settings](#open-the-connections-settings), set **SSH host** to the `user@hostname` or `~/.ssh/config` name that you type after `ssh`. Set **SSH key (optional)** to any key file that you pass with `-i`.
* **`Password or code not accepted`, or `Sign in to <host> again`**: sign in again

If the machine still refuses the login, send its administrator your username, the [`ssh -v`](#try-an-ssh-connection-in-a-terminal) output, and the fingerprint of any key that you sign in with. To print the fingerprint, run `ssh-keygen -l -f ~/.ssh/id_ed25519.pub` in a terminal on your computer, replacing `~/.ssh/id_ed25519.pub` with your own key file.

### Timeouts and jump host failures

If you see `Proxy or jump host didn’t connect` or `Check the proxy or jump host for <host>`, select **View details** to read the jump host's or `ProxyCommand`'s output. If the output doesn't show the cause, [try the connection in a terminal](#try-an-ssh-connection-in-a-terminal).

Desktop can show `Change how you reach <host>’s jump host`, or a jump host that you reach through a `ProxyCommand` can ask for a password or code. In either case, replace or rewrite `ProxyCommand` in your computer's `~/.ssh/config`:

* **Switch to `ProxyJump`**: replace the `ProxyCommand` line with `ProxyJump <jump host>`
* **Keep `ProxyCommand`**: write the command as `ssh -W %h:%p <jump host>`, using `ssh` and not its absolute path. Move any other option, such as `-i` or `-o`, into the jump host's own `Host` entry.

If a connection times out, for example with `Connecting to <host> timed out`, increase `ConnectTimeout`:

**1. Choose a value for ConnectTimeout**

Jump host, `ProxyCommand`, and slow connections need these `ConnectTimeout` values:

* **You connect through a jump host or a `ProxyCommand`**: more than 90 seconds. Add any time that the jump host waits for you, such as for an approval on your phone.
* **The remote machine takes more than 30 seconds to respond**: more than its response time, because Desktop's default `ssh` timeout is 30 seconds

**2. Set ConnectTimeout**

In `~/.ssh/config` on your computer, set `ConnectTimeout` in the remote machine's `Host` entry. If you entered `user@hostname` in the **SSH host** field, name the entry `Host hostname`. Keep the entry above any `Host *` entry that sets `ConnectTimeout`, because `ssh` uses the first value that it finds for a host.

This example uses a jump host and a 120-second timeout:

```text theme={null}
Host devbox
  HostName devbox.internal.example.com
  User alice
  ProxyJump bastion.example.com
  ConnectTimeout 120
```

**3. Restart Desktop**

Quit and reopen Desktop.

If the remote machine itself waits at login for an approval on your phone, you have at most 75 seconds to approve, however high you set `ConnectTimeout`.

### Changed or untrusted host key

These messages mean that Claude Desktop refused the [host key](/docs/en/desktop-ssh#check-a-remote-machines-host-key) that a machine presented:

* `Host key changed or not trusted` or `Host key changed`
* `<host>’s host key is not trusted` or `<host>’s host key has changed`
* `SSH host key verification failed` or `Host denied (verification failed)`

> [!WARNING]
>
> A machine that was rebuilt or reinstalled presents a new key, and so does something that intercepts the connection. If you've connected before and nothing changed on the machine, don't connect.

Check the key before you connect again:

* **Desktop shows a Review new key button**: select it, and [compare](/docs/en/desktop-ssh#check-a-remote-machines-host-key) the fingerprint that Desktop shows with the machine's own. If they match, select **Trust new key**, which replaces every key saved for that host. Otherwise, select **Cancel** and don't connect. If someone else manages the machine, tell them which fingerprint Desktop showed you.
* **Desktop names a command or a setting**: trust a key only if its fingerprint [matches the machine's own](/docs/en/desktop-ssh#check-a-remote-machines-host-key), and do what Desktop says
* **Desktop shows no button, command, or setting, shows `Couldn’t show the new key`, or refuses the key again**: [check the key from a terminal](#check-the-host-key-from-a-terminal)

#### Check the host key from a terminal

To see what `ssh` says about the host key, [connect in a terminal](#try-an-ssh-connection-in-a-terminal) on your computer. Read which machine `ssh` names in its message, because the key can belong to a jump host between your computer and the remote machine.

The following are some ways that `ssh` responds to the host key:

| What `ssh` does | What to do |
| - | - |
| Asks whether to continue connecting | [Compare](/docs/en/desktop-ssh#check-a-remote-machines-host-key) the fingerprint that `ssh` shows with that machine's own. Answer `yes` only if they match. If they differ, or you can't check, don't connect. |
| Warns that the host key has changed | [Compare](/docs/en/desktop-ssh#check-a-remote-machines-host-key) the warning's fingerprint with that machine's own. If they differ, or you can't check, don't connect. Only if they match, find `Offending <type> key in <file>:<line>` in the warning, open that file in a text editor, and delete that line. Then run `ssh` again. |
| Refuses an unknown host key, without asking | Get that machine's `known_hosts` line from whoever manages it, not over the connection that you're checking. Add the line to your `known_hosts` file, with the name from `ssh`'s message as the line's hostname, and run `ssh` again. |
| Logs in, or asks for a password, without a question about the key | Don't enter a password. [Check the keys that `ssh` already trusts](#check-the-keys-that-ssh-already-trusts). |

Once `ssh` accepts a key that you checked, try again in Claude Desktop. If Desktop refuses the key again, [get Desktop's logs](#get-claude-desktops-logs).

#### Check the keys that `ssh` already trusts

Rerun the same `ssh` command with `-v -S none` added, and don't enter a password. In its output, a `Server host key:` line shows a fingerprint, and the next `Host '<name>' is known` line names the machine that it belongs to. [Compare](/docs/en/desktop-ssh#check-a-remote-machines-host-key) each fingerprint that you find with that machine's own.

* **A jump host has no `Server host key:` line**: run `ssh -v -S none <jump host>` too, and compare that fingerprint in the same way.
* **A fingerprint doesn't match, or you can't check it**: don't connect again. Remove the saved key: under `Host '<name>' is known`, the line `Found key in <file>:<line>` names the file that contains it. Run `ssh-keygen -R "<name>" -f <file>`. If you keep host keys in more than one file, remove the key from each. If you can't change a file, tell whoever manages your computer.
* **Every fingerprint matches**: retry in Desktop. If Desktop refuses the key again, [get Desktop's logs](#get-claude-desktops-logs).

### Old encryption methods and `Incompatible SSH server`

These messages mean that the SSH server or your key needs a different encryption method:

* A warning that Claude may stop connecting to a host
* `Incompatible SSH server`, or `Ask <host>’s admin to update its SSH server`
* `DSA keys not supported`, or `Add a newer SSH key on <host>`

To see which method to change, select **Details** in the warning or **View details** in the error. Make the matching change, then quit and reopen Claude Desktop:

* **`SSH key exchange`, or `no matching key exchange`**: [add a key exchange method to the server](#add-a-key-exchange-method-to-an-ssh-server)
* **`SSH key type ssh-dss (DSA)`, or an error about DSA keys**: if `ssh-add -l` lists your DSA key, add an ECDSA key. Otherwise, follow the steps under **Details** or **View details**. Leave the DSA key where it is, including in your SSH agent, which may have your only copy.

  To add the ECDSA key, use PowerShell on Windows:

  1. To create a key, run `ssh-keygen -t ecdsa -b 384` and accept the default file name. If it asks whether to overwrite a file, enter `n`, and use your existing `id_ecdsa` key for the next steps.
  2. To load the key into the SSH agent, run `ssh-add`.
  3. To add the key to each Linux or macOS server that you reach with the DSA key, run this command. Replace `<host>` with the connection's **SSH host** value. If the connection has an **SSH port** value, add `-p <port>` before the host. On a Windows server, add the line in `id_ecdsa.pub` to the account's `authorized_keys` file instead.

     ```powershell theme={null}
     cat ~/.ssh/id_ecdsa.pub | ssh -o PubkeyAcceptedKeyTypes=+ssh-dss <host> "(echo; cat) >> .ssh/authorized_keys"
     ```
  4. To check the new key, run `ssh <host>`, with the same `-p <port>` if you used it in step 3. If you're signed in without entering your account's password, the key works.
* **`no matching` followed by `host key`, `cipher`, or `MAC`**: ask the server's administrator to update its SSH server

#### Add a key exchange method to an SSH server

To add a key exchange method that Claude Desktop accepts, follow these steps on the SSH server, or on the jump host if the text says `jump host`. To avoid locking yourself out, keep one SSH login open until a second login works.

1. If you sign in with a DSA key, [add an ECDSA key](#old-ssh-encryption-methods) first, because an updated server can refuse DSA keys.
2. Update OpenSSH.
3. Check `sshd_config` and the files in `/etc/ssh/sshd_config.d/`.
4. Add `ecdh-sha2-nistp521` to each `KexAlgorithms` line whose list doesn't start with a hyphen.
5. If you edited a line, test the configuration with `sudo sshd -t`, then reload `sshd`.

### Remote setup failure after SSH login

These messages mean that the SSH login worked, but Claude Desktop couldn't copy Claude Code to `~/.claude/remote/` on the remote machine or start it there:

* `Remote setup failed` or `Setup didn’t finish`
* `Couldn’t set up Claude Code on <host>` or `Claude Code won’t start on <host>`

These codes, shown in square brackets in the message, have their own steps:

* **`[CLI_UNRESPONSIVE]`**: wait a minute, then try again
* **`[LINE_NOT_RUN]`**: do the checks that the message names. If a `ForceCommand` wrapper, a command filter, or a session recorder refuses Desktop's commands before your shell runs them, ask the machine's administrator to let your account's commands through unfiltered.

For any other message, check the [remote machine requirements](/docs/en/desktop-ssh#remote-machine-requirements).

If you see the message again, or it only says to try again or ask the machine's administrator, send that administrator the full message, code included, and [Desktop's logs](#get-claude-desktops-logs).

## Stopped sessions

To continue a stopped task, see [Continue a task when you come back](/docs/en/desktop-ssh#continue-a-task-when-you-come-back).

### Error cards in a session

Some error cards in an SSH session report a stopped session, a missing conversation, a lost connection, or a folder that macOS can block:

| Card title | What it means | What to do |
| - | - | - |
| `Session was interrupted` | The session stopped, for example because the Claude Code process on the remote machine ended | Select **Try again** or send `continue`, unless the card says to send your message again |
| `<host> doesn’t have this conversation` | Claude Code didn't find the conversation's [saved history](/docs/en/sessions#where-transcripts-are-stored), which is under `~/.claude/projects/` on the remote machine by default | Restore `~/.claude/projects/` if it's missing for your SSH user, for example by mounting the home directory, then select **Try again**. If you select **Start fresh**, the session can't return to the earlier conversation. |
| `Lost connection to Claude Code on <host>` | Claude Desktop can't tell whether Claude Code's work on the remote machine is still in progress | If the work must not run twice, first check on the remote machine whether it has finished. If you select **Continue here anyway**, Claude Code can repeat that work. Don't run `claude --resume` for the conversation on the remote machine, because the conversation's Claude Code process may still be running. |
| `Couldn’t access this folder`, or `Couldn’t open this path` when you browse for a folder, on a macOS remote machine | macOS can keep SSH logins out of folders under `~/Desktop`, `~/Documents`, and `~/Downloads` | Move the project out of `~/Desktop`, `~/Documents`, or `~/Downloads` to another folder in your home directory. Alternatively, an administrator of that Mac can turn on [**Allow full disk access for remote users**](https://support.apple.com/guide/mac-help/mchlp1066/mac) under **System Settings > General > Sharing > Remote Login**. That setting gives every remote user full access to the disk on that Mac. |

If the same card keeps coming back, [get Desktop's logs](#get-claude-desktops-logs).

### Task stopped while you were away

While Claude Desktop is disconnected, a task can stop or wait, for example:

* **Claude Code's sign-in on the remote machine expired**: the task waits until Desktop reconnects, or stops with `Claude Code on <host> stopped when its sign-in ended`. To avoid this next time, follow [Keep a task running overnight](/docs/en/desktop-ssh#keep-a-task-running-overnight).
* **Claude needs an approval or an answer from you**: to have Claude ask less often, see [Reduce permission prompts and questions](/docs/en/desktop-ssh#reduce-permission-prompts-and-questions)

To continue a task that stopped while you were away, open its session, then select **Try again** or send a message in the task's conversation.

> [!WARNING]
>
> If you continue a conversation from a terminal on the remote machine, don't run `claude --resume` for it while its Claude Code process is still running. Both processes then write to the same conversation. If you aren't sure, add the `--fork-session` flag, which continues in a copy of the conversation. Both processes still work on the same files.

### Reconnect after sleep or a network loss

If you see `Can’t reach <host>, and automatic retries have stopped.`, select **Retry**. If **Retry** fails, [check whether `ssh` also fails in a terminal and follow the step for your result](#try-an-ssh-connection-in-a-terminal).

## SSH works in a terminal but not in Claude Desktop

The following SSH setups can work with `ssh` in a terminal and still fail to connect or work differently in Claude Desktop:

* [`ProxyJump`, SSH certificates, or Kerberos, on Windows](#proxyjump-certificates-and-kerberos-on-windows)
* [A `ProxyCommand` that needs shell variables or AWS credentials, on macOS or Linux](#shell-variables-and-aws-credentials-in-a-proxycommand)
* [A `RemoteCommand` that enters a container](#sessions-in-a-container)
* [Port forwarding](#reach-a-port-on-the-remote-machine)
* [A macOS remote machine that connects to other devices on its local network](#no-route-to-host-on-a-macs-local-network)

If you don't use any of these setups, [get Desktop's logs](#get-claude-desktops-logs) to troubleshoot the connection.

### `ProxyJump`, Kerberos, and host key check messages on Windows

If you see one of these messages on Windows, Claude Desktop is connecting with its own built-in SSH client instead of Microsoft's OpenSSH client:

* `ProxyJump isn’t supported`, or `<host> needs a jump host, which Claude can’t use here`
* `Kerberos isn’t supported`, or `<host> needs Kerberos, which Claude can’t use here`
* `Host key can’t be checked`, or `Claude can’t check <host>’s key here`

The built-in client also ignores some settings in your SSH config, such as the `CertificateFile` setting.

To connect through Microsoft's OpenSSH client, follow these steps:

**1. Replace a Microsoft Store install**

If you installed Desktop from the Microsoft Store, install it with the download buttons on the [Desktop page](/docs/en/desktop) so that Desktop can use Microsoft's OpenSSH client.

**2. Check the OpenSSH client's version**

In PowerShell, run `ssh -V`. You need `OpenSSH_for_Windows_` and 9.4 or later in the output.

**3. Install or update the client**

If the output shows anything else, add the **OpenSSH Client** optional feature in Windows and install pending Windows updates, or install [Microsoft's newer OpenSSH build](https://learn.microsoft.com/en-us/troubleshoot/windows-server/system-management-components/upgrade-in-box-openssh-to-latest-openssh-release).

Then quit and reopen Desktop.

If you see the same message again and someone else manages your Windows computer, send them [Desktop's logs](#get-claude-desktops-logs).

### `Proxy program not found`, or a `ProxyCommand` that works only in a terminal

On macOS and Linux, a `ProxyCommand` can work in your terminal and fail in Claude Desktop. It can lack an environment variable that your login shell doesn't export when Desktop starts. Export the variable in a shell startup file, such as `~/.zshrc`, then quit and reopen Desktop.

You can fix proxy program and AWS CLI errors on macOS and Linux in the following ways:

* **`Proxy program not found`, or `Install <host>’s proxy program, or fix its path`**: give the program's full path in the `ProxyCommand`, or export a `PATH` that includes its folder
* **`You must specify a region` or `Unable to locate credentials` from the AWS CLI**: if your shell exports `AWS_SESSION_TOKEN`, `AWS_SECURITY_TOKEN`, or `AWS_CREDENTIAL_EXPIRATION`, the `ProxyCommand` doesn't get the shell's AWS credentials, `AWS_REGION`, or `AWS_PROFILE`. In the `aws` command of your `ProxyCommand`, name a profile with `--profile`. The profile in `~/.aws/config` has to set a region and get credentials without input from you, such as with `credential_process`.

### Sessions in a container

To run a session inside a container that publishes no SSH port, connect with a `ProxyCommand`. If the `~/.ssh/config` entry that you connect with uses `RemoteCommand` to enter a container, the session runs on the machine that `ssh` logs in to, not in the container.

The following `~/.ssh/config` entry starts an SSH server in the container for each connection. Replace the Docker container `devbox`, its user `dev`, and the machine `build.example.com` with your own:

```text theme={null}
Host devbox-container
  User dev
  ProxyCommand ssh build.example.com docker exec -i devbox /usr/sbin/sshd -i
```

If your entry for `build.example.com` sets `RemoteCommand` or `RequestTTY`, take both out. After that, `ssh build.example.com` opens a shell on that machine, not in the container.

The container needs the OpenSSH server and a host key that persists across image rebuilds, and `ssh` must log in as the container user (`dev` here) without prompting you. Run `ssh devbox-container` in a terminal on your computer. Fix what it reports, and run it again until it opens a shell in the container without a prompt:

* **`ssh` reports `Cannot execute command-line and remote command.` or `Bad packet length`**: your entry for `build.example.com` still sets `RemoteCommand` or `RequestTTY`
* **`ssh` reports `Connection closed by UNKNOWN port 65535`**: to test the container's SSH server setup, run `ssh build.example.com docker exec devbox /usr/sbin/sshd -t` in the same terminal.
  * If it prints `Missing privilege separation directory: /run/sshd`, create that folder in the container.
  * If it prints `no hostkeys available` and the container has host keys, add `-u root` after `exec` in this command and in the entry.

Then enter `devbox-container` in the **SSH host** field.

### Reach a port on the remote machine

To open a dev server on the remote machine in your browser, forward its port in a terminal on your computer. Claude Desktop leaves port forwarding off on its connection to the remote machine.

This example forwards port 3000 on a remote machine that you reach with `ssh devbox`:

```bash theme={null}
ssh -N -L 3000:localhost:3000 devbox
```

Once connected, the command prints nothing. Leave it running, and open `http://localhost:3000`. If you need to specify an SSH port or a key to connect to the remote machine, pass the port with `-p` or the key with `-i`. If `ssh` prints `open failed: administratively prohibited`, ask the machine's administrator to enable `AllowTcpForwarding` in `sshd_config`.

### `No route to host` on a Mac's local network

On a macOS remote machine, macOS can block your session from the Mac's local network. A command that connects to another device on that network then fails with `No route to host`, even though it works over `ssh` in a terminal.

To let the session reach the network, ask an administrator of that Mac to [add the network to the Mac's allowed local networks](https://developer.apple.com/documentation/technotes/tn3179-understanding-local-network-privacy), then restart the Mac. Every program on the Mac can then reach that network. The setting requires macOS 15.5 or later.

## API, proxy, and certificate errors

Set the [proxy and CA variables](/docs/en/network-config) in `~/.claude/settings.json` on your Linux remote machine if it needs a proxy or CA certificate and you see one of these messages:

* `The connection from <host> to the API failed`
* `Claude Code on <host> couldn’t verify the API connection’s certificate`

An SSH session can start without the proxy and CA variables that you set in these files:

* `/etc/profile`
* `~/.profile`
* `~/.bash_profile`
* `~/.zprofile`
* `~/.zshrc`

Keep any keys already in `settings.json` when you add the variables.

This example sets a proxy and a [CA certificate file](/docs/en/network-config#custom-ca-certificates):

```json theme={null}
{
  "env": {
    "HTTPS_PROXY": "http://proxy.example.com:8080",
    "NODE_EXTRA_CA_CERTS": "/etc/ssl/certs/example-ca.pem"
  }
}
```

Then resend your message to Claude. If it still fails, start a new session. If the new session fails too, check whether [another file sets a proxy or CA variable](#change-a-variable-that-the-remote-machine-sets-elsewhere).

### Change a proxy or CA variable set outside `settings.json`

A session can still fail after you [add the variables to `settings.json`](#api-proxy-and-certificate-errors), or show `The proxy setting isn’t a valid URL`. Another file on your Linux remote machine may then set the same variable. That file's value can [take precedence](/docs/en/settings-reference#how-env-values-interact-with-your-shell) over the one in `settings.json`. To change the value in that file, follow these steps:

**1. List the remote machine's environment variables**

In a terminal on your computer, run `ssh devbox env`, with your own host in place of `devbox`.

**2. Change the variable**

If the output shows a proxy or CA variable, change it in the file that sets it, such as `~/.zshenv`, `/etc/environment`, or `~/.bashrc` on the remote machine.

**3. Stop Desktop's helper program so that sessions get the new value**

This step interrupts your running tasks. Quit Desktop and end the processes of the helper program that Desktop runs on the remote machine, as in the [steps that remove it](/docs/en/desktop-ssh-admin#remove-desktops-helper-and-claude-code-for-one-user). Stop before the step that deletes the `~/.claude/remote/` folder.

## MCP servers that are missing or wait for sign-in

If an MCP server from `claude_desktop_config.json` is missing from an SSH session or doesn't start there, enter `/mcp` in the prompt box to open the **MCP servers** dialog. Select the server in the dialog and read its status line to see why.

### Sign in to an MCP server on an SSH host

To sign in to an MCP server whose status line reads `Needs a browser sign-in on <host>.`, get the server's sign-in link from a terminal on the remote machine. Then open the link in a browser on your computer.

The following steps are for a Linux remote machine and an MCP server whose entry in your computer's `claude_desktop_config.json` runs [`mcp-remote`](https://www.npmjs.com/package/mcp-remote) without an `env` block:

**1. Stop your server's mcp-remote processes**

In a terminal on the remote machine, list your `mcp-remote` processes:

```bash theme={null}
pgrep -u "$(id -un)" -af '^[^ ]*node [^ ]*/mcp-remote '
```

If any lines contain your server's URL, run `kill` with the PID at the start of each one.

**2. Run the server's command**

In the same terminal, run your server's command from `claude_desktop_config.json`, as in this example, and leave it running:

```bash theme={null}
npx mcp-remote https://mcp.example.com/mcp
```

**3. Approve the sign-in**

In your computer's browser, open the link printed under `Please authorize this client by visiting:` and approve the sign-in. When the browser redirects to an `http://localhost:` URL, copy the full URL and ignore any page load error.

**4. Send the localhost URL to mcp-remote**

In a second terminal on the remote machine, run this command, which shows no prompt, then paste the `http://localhost:` URL and press **Enter**:

```bash theme={null}
read -r url && printf 'url = "%s"\n' "$url" | curl --noproxy localhost -K -
```

The output includes `Authorization successful!`.

**5. Reconnect the server**

Press `Ctrl+C` in the first terminal. Then enter `/mcp` in Desktop's prompt box and select **Reconnect** in the server's row.

## Plugin hooks that don't run in an SSH session

When Claude Desktop copies a plugin to the remote machine, it can omit the plugin's [hooks](/docs/en/hooks), and those hooks don't run in SSH sessions. For example, Desktop omits them when your computer or the remote machine runs Windows.

> [!WARNING]
>
> If your organization relies on a hook to block actions, ask your administrator to [define the hook on the remote machine](/docs/en/desktop-ssh-admin#define-a-guardrail-hook).

You can make a plugin's hooks run in the following ways:

* **You see `<plugin> runs without its hooks on <host>` with a step to take**: follow the step, then start a new session
* **You see `A hook of the "<plugin>" plugin gave no usable answer`**: on the remote machine, install the programs that the hook's command calls, such as `python3` or `jq`
* **The plugin comes from your organization**: ask your organization's administrator to [define the hook on the remote machine](/docs/en/desktop-ssh-admin#define-a-guardrail-hook)
* **Any other plugin, unless your organization relies on its hook to block actions**: [install the plugin on the remote machine](#install-a-plugin-on-the-remote-machine). If your organization [limits hooks](/docs/en/desktop-ssh-admin#restrict-hooks-in-ssh-sessions), ask your administrator to [add the hook to managed settings](/docs/en/desktop-ssh-admin#define-a-guardrail-hook) instead.

### Install a plugin on the remote machine

To run a plugin's hooks in SSH sessions, [install the plugin](/docs/en/plugins/install#install-a-plugin) in a terminal on the remote machine, from the plugin marketplace that you used on your computer. If the terminal doesn't find the `claude` command, [install Claude Code](/docs/en/setup#install-claude-code) on that machine first, because the Claude Code that Desktop installs there isn't on your `PATH`. Then start a new session and check that the hook runs.

## Get Claude Desktop's logs

To get `ssh.log`, Desktop's record of its SSH connections, open **Help > Troubleshooting** and select the item for your system:

* **macOS**: **Show Logs in Finder**
* **Windows**: **Show Logs in File Explorer**
* **Linux**: **Show Logs in File Manager**

Desktop saves a zip file of its logs in your Downloads folder.

> [!WARNING]
>
> Look through the files before you send them, because they can include names and other details from your environment.

Send the zip file to whoever manages the remote machine, and tell them which host failed and when, because the logs may not name the host. If you manage the machine yourself, see [Still stuck?](/docs/en/desktop#still-stuck).

## Related resources

* [SSH sessions in Claude Desktop](/docs/en/desktop-ssh)
* [Manage SSH sessions for your organization](/docs/en/desktop-ssh-admin)
* [SSH sessions with a third-party provider](https://claude.com/docs/third-party/claude-desktop/ssh-remote-sessions)