# Claude Code Desktop in WSL
Source: https://code.claude.com/docs/en/desktop-wsl

Run Code sessions inside a WSL 2 distribution on Windows

On Windows, the Code tab can run a session inside a WSL 2 distribution instead of on Windows itself. The session's Claude Code process, its tools, and git all execute inside the distribution, using its Linux toolchain and native Linux paths, the same environment your project targets.

Use a WSL session when your repository lives inside the distribution's filesystem. Working on those files from Windows goes through a network filesystem, which is slow and breaks file watching; running the session inside the distribution avoids both.

## Requirements

* Windows 10 or 11 with [WSL 2](https://learn.microsoft.com/windows/wsl/install). WSL 1 isn't supported.
* At least one installed distribution (for example, Ubuntu).
* `git` installed inside the distribution.

## Start a WSL session

**1. Pick a distribution**

Start a new session in the Code tab, then pick one of your installed WSL 2 distributions:

* **With the prompt box in the middle of the window**: open the **Runs on** menu, the second control under the box, then the **Other machines** submenu. If the **Runs on** menu is hidden, open the folder menu, the first control, and look under **Environments > Other machines**.
* **With the prompt box anywhere else**: open the [environment selector](/docs/en/desktop#start-a-session) under the box, or above it in the [earlier layout](/docs/en/desktop#check-which-layout-you-have), and look under **WSL**

**2. Choose a folder**

The session starts in the distribution's home directory. Use the folder picker to choose a project folder. Browsing happens inside the distribution, with Linux paths like `/home/you/project`.

**3. Trust the folder**

The first session in a folder shows the workspace trust dialog. You grant trust per distribution and folder. A folder you trust in one distribution isn't trusted in another distribution or at the same path on Windows.

The first session in a distribution takes a little longer while Claude sets up inside it. You can also open a `\\wsl.localhost\...` folder from the normal folder picker, and it reopens inside that distribution.

## What works in a WSL session

Parallel sessions, side chats, visual diff review, branch and pull request status, and worktrees all work, backed by the git and toolchain inside the distribution. "Open in editor" opens VS Code connected to the distribution through [Remote - WSL](https://code.visualstudio.com/docs/remote/wsl).

If a Desktop feature is unavailable or limited in a WSL session, check whether it's one of these:

* **Terminal and connectors**: your session may lack the [integrated terminal](/docs/en/desktop#run-commands-in-the-terminal), [connectors](/docs/en/desktop#connect-external-tools), or both. See [If the terminal or connectors are unavailable](#check-for-the-terminal-and-connectors).
* **[Plugins](/docs/en/desktop#install-plugins)**: not available in WSL sessions
* **File editing**: if the [file pane](/docs/en/desktop#open-and-edit-files) is view-only, ask Claude to edit the file
* **Attachments**: if the **+** menu shows **Add image** in place of **Add files or photos**, you can attach only images. See [Add files and context to prompts](/docs/en/desktop#add-files-and-context-to-prompts).

### If the terminal or connectors are unavailable

You can't turn on the integrated terminal or connectors for a WSL session in settings:

* **Claude account**: [update Desktop](/docs/en/desktop#check-your-version)
* **[Third-party provider](/docs/en/third-party-integrations)**: before Claude Desktop v7.37095.0, the **Connectors** entry in the **+** menu is grayed out in WSL sessions, and from that version on you can use it. If [your version](/docs/en/desktop#check-your-version) is earlier, select **Help > Check for Updates…**, or ask your administrator to update Desktop if you don't see that item. For a Microsoft Store install, update in the Store.

## Managed devices

On devices managed by an organization, WSL sessions may be unavailable. If session start fails with a message that the device is managed, that's controlled by your administrator. Administrators: see [how settings reach devices](/docs/en/admin-setup#decide-how-settings-reach-devices) in the deployment guide.