# Error reference
Source: https://code.claude.com/docs/en/errors

Look up Claude Code runtime error messages with what each one means and how to fix it.

This page lists runtime errors Claude Code displays and how to recover from each one, plus what to check when responses seem off without an error. For installation errors such as `command not found` or TLS failures during setup, see [Troubleshoot installation and login](/docs/en/troubleshoot-install).

Except for [Wrapper and IDE errors](#wrapper-and-ide-errors), which the launching program prints rather than Claude Code itself, these errors and recovery commands apply across the CLI, the [Desktop app](/docs/en/desktop), and [cloud sessions](/docs/en/claude-code-on-the-web), since all three wrap the same Claude Code CLI. For other surface-specific issues, see the troubleshooting section on that surface's page.

> [!NOTE]
>
> Claude Code calls the Claude API for model responses, so most runtime errors map to an underlying API error code. This page covers what each error means inside Claude Code and how to recover. For the raw HTTP status code definitions, see the [Claude Platform error reference](https://platform.claude.com/docs/en/api/errors).

## Find your error

The following table lists error messages and the section or step for each.

| Message | Section |
| :- | :- |
| `API Error: 500 Internal server error` | [Server errors](#api-error-500-internal-server-error) |
| `API Error: Repeated 529 Overloaded errors` | [Server errors](#api-error-repeated-529-overloaded-errors) |
| `Opus is experiencing high load` / `Fable is experiencing high load` | [Server errors](#api-error-repeated-529-overloaded-errors) |
| `Request timed out` | [Server errors](#request-timed-out), or [Network](#unable-to-connect-to-api) if the message mentions your internet connection |
| `API Error: No response from API` | [Server errors](#no-response-from-api) |
| `API Error: Stream idle timeout - no chunks received` | [Streaming idle watchdogs](/docs/en/network-config#streaming-idle-watchdogs), or [Long thinking ends in proxy timeouts](/docs/en/claude-apps-gateway-deploy#long-thinking-ends-in-proxy-timeouts) behind a Claude apps gateway |
| `Server error mid-response. The response above may be incomplete.` | [Server errors](#the-response-above-may-be-incomplete) |
| `Connection lost mid-response` / `Your computer went to sleep mid-response` / `The response stopped arriving` | [Server errors](#the-response-above-may-be-incomplete) |
| `Connection closed mid-response` / `Response stalled mid-stream` | [Server errors](#the-response-above-may-be-incomplete) |
| `Part of the response never arrived` / `The response stream was malformed` | [Server errors](#the-response-above-may-be-incomplete) |
| `API Error: Content block not found` / `API Error: Content block already closed` / `API Error: Stream event unreadable` | [Server errors](#the-response-above-may-be-incomplete) |
| `Connection lost before a response was produced` / `Your computer went to sleep before a response was produced` / `The response stalled before a response was produced` | [Automatic retries](#automatic-retries) |
| `Connection closed while thinking` / `Response stalled while thinking` | [Automatic retries](#automatic-retries) |
| `Connection lost while your computer was asleep` | [Automatic retries](#automatic-retries) |
| `The model's tool call could not be parsed (retry also failed).` | [Automatic retries](#automatic-retries) |
| `<model> is temporarily unavailable, so auto mode cannot determine the safety of...` | [Server errors](#auto-mode-cannot-determine-the-safety-of-an-action) |
| `The request to <model> failed with HTTP <status>, so auto mode cannot determine the safety of...` | [Server errors](#auto-mode-cannot-determine-the-safety-of-an-action) |
| `Auto mode could not evaluate this action and is blocking it for safety` | [Server errors](#auto-mode-cannot-determine-the-safety-of-an-action) |
| `Not run · auto mode's check had no usable answer` | [Server errors](#auto-mode-cannot-determine-the-safety-of-an-action) |
| `Agent's <tool> not run · auto mode's check had no usable answer` / `<N> agent actions not run · auto mode's check had no usable answer` | [Server errors](#auto-mode-cannot-determine-the-safety-of-an-action) |
| `Auto mode classifier transcript exceeded context window` | [Server errors](#auto-mode-cannot-determine-the-safety-of-an-action) |
| `Agent aborted: auto mode classifier request refused by the safety safeguard` | [Server errors](#auto-mode-cannot-determine-the-safety-of-an-action) |
| `The server-side auto mode classifier gave no verdict` | [Server errors](#the-server-returned-no-safety-verdict) |
| `The action didn't run because the conversation is too long for auto mode's safety check` | [Server errors](#the-server-returned-no-safety-verdict) |
| `Auto mode can't check this action because the conversation is too long for its safety check` | [Server errors](#the-server-returned-no-safety-verdict) |
| `Something on the network between this self-hosted runner and Anthropic may be blocking auto mode's safety check` | [Make the session eligible](/docs/en/auto-mode-classifier-billing#make-the-session-eligible) |
| `Auto mode fell back to billed classifier requests` | [What else `denyInsteadOfPrompting` stops](/docs/en/settings-reference#what-else-denyinsteadofprompting-stops) |
| `Auto mode's built-in safety check ends by <date>` / `Starting <date>, auto mode will require server-side safety checks`, from v2.1.348 | [Server-side classifier review](/docs/en/permission-modes#server-side-classifier-review) |
| `<tool> was not reviewed and did not run: the conversation is too long for auto mode's classifier` | [Server errors](#was-not-reviewed-and-did-not-run) |
| `Auto mode is unavailable — the server returned no safety verdict for the last 10 responses` | [Server errors](#the-server-returned-no-safety-verdict) |
| `Agent terminated early due to an API error` | [Server errors](#agent-terminated-early-due-to-an-api-error) |
| `You've hit your session limit` / `You've hit your weekly limit` / `You've hit your Opus limit` / `You've hit your Sonnet limit` | [Usage limits](#youve-hit-your-session-limit) |
| `Usage credits required for 1M context` | [Usage limits](#usage-credits-required-for-1m-context) |
| `Usage credits ran out before the response was finished.` | [Add usage credits](/docs/en/costs#add-usage-credits-to-your-subscription) |
| `the prompt to confirm went unanswered · nothing was sent`, from v2.1.324 | [Usage limits](#the-prompt-to-confirm-went-unanswered) |
| `Claude stopped here · send a message to be asked again` | [Usage limits](#the-prompt-to-confirm-went-unanswered) |
| `Claude stopped here because <model> now requires usage credits` | [Usage limits](#the-prompt-to-confirm-went-unanswered) |
| `Out of usage credits · waiting for auto-reload` | If the request still fails after the wait, [add usage credits](/docs/en/costs#add-usage-credits-to-your-subscription). |
| `Usage limit reached · wrapping up` | [Keep working briefly past a usage limit](/docs/en/interactive-mode#keep-working-briefly-past-a-usage-limit) |
| `Server is temporarily limiting requests` | [Usage limits](#server-is-temporarily-limiting-requests) |
| `Request rejected (429)` | [Usage limits](#request-rejected-429) |
| `Credit balance is too low` | [Usage limits](#credit-balance-is-too-low) |
| `You've hit your monthly spend limit` / `You've hit your individual spend limit` / `You've hit your org's monthly spend limit` / `You've hit your channel's monthly spend limit` / `You've hit your team's shared budget` / `You've hit your individual usage limit` | [Usage limits](#youve-hit-your-monthly-spend-limit) |
| `Could not update your spend limit` / `Could not remove your spend limit` | [Usage limits](#could-not-update-your-spend-limit) |
| `spend limit reached` / `spend limit unavailable` / `This request exceeds your group's budget` | [Usage limits](#spend-limit-reached) |
| `Usage is paused for your organization` | [Contact support](https://support.claude.com/en/articles/9015913-how-to-get-support) |
| `Not logged in · Please run /login` | [Authentication](#not-logged-in) |
| `Couldn't save your login` | [Authentication](#couldnt-save-your-login) |
| `Sign in again to take your previous account or API key off the config file.` | [Authentication](#sign-in-again-to-take-your-previous-account-or-api-key-off-the-config-file) |
| `Your account or API key may still be in the config file. Run claude auth logout.` | [Authentication](#your-account-or-api-key-may-still-be-in-the-config-file) |
| `Logged out on this computer, but Anthropic didn't confirm the login was revoked` | [Claude Code settings on claude.ai](https://claude.ai/settings/claude-code) |
| `Authentication required · Sign in again to continue` | [Authentication](#not-logged-in) |
| `Couldn't revoke the MCP sign-in for` / `Couldn't revoke <N> MCP sign-ins` | Revoke each sign-in at the service the message names. |
| `Couldn't finish removing your saved GitLab` | Revoke each token at the service that issued it. |
| `Sign in again to continue`, on a card in the Code tab | [Wrapper and IDE errors](#claude-code-needs-a-recent-sign-in) |
| `Sign in again to use Claude Code`, in a banner in the Code tab | [Wrapper and IDE errors](#claude-code-needs-a-recent-sign-in) |
| `Could not resolve authentication method` | [Authentication](#could-not-resolve-authentication-method) |
| `Invalid API key` | [Authentication](#invalid-api-key) |
| `Your apiKeyHelper script is failing` | [Authentication](#your-apikeyhelper-script-is-failing) |
| `Your organization's settings need an update` | [Authentication](#claude-code-didnt-send-your-claude-ai-login) |
| `Couldn't load your organization's settings. Check your connection` | [Authentication](#claude-code-didnt-send-your-claude-ai-login) |
| `Restart Claude Code to finish signing in` | [Authentication](#claude-code-didnt-send-your-claude-ai-login) |
| `Invalid auth token · Fix external auth token` | [Authentication](#invalid-request-header-value) |
| `Invalid ANTHROPIC_CUSTOM_HEADERS · Fix the environment variable` | [Authentication](#invalid-request-header-value) |
| `Invalid request header from the environment · Fix the environment variable` | [Authentication](#invalid-request-header-value) |
| `This organization has been disabled` / `Your ANTHROPIC_API_KEY belongs to a disabled organization` | [Authentication](#this-organization-has-been-disabled) |
| `Your organization has disabled API key authentication` | [Authentication](#your-organization-has-disabled-api-key-authentication) |
| `Your organization has disabled Claude subscription access` | [Authentication](#your-organization-has-disabled-claude-subscription-access) |
| `Claude Code has been disabled for your organization` | [Authentication](#claude-code-has-been-disabled-for-your-organization) |
| `Scheduled tasks are off for your organization` | [Authentication](#routines-are-disabled-by-your-organizations-policy) |
| `Routines are off for your organization` | [Authentication](#routines-are-disabled-by-your-organizations-policy) |
| `Remote Control is only available when using Claude via api.anthropic.com` | [Authentication](#remote-control-requires-the-anthropic-api) |
| `OAuth token refresh failed — run /login to re-authenticate` | [Authentication](#remote-control-couldnt-refresh-your-login) |
| `JWT refresh failed: no OAuth token — run /login` | [Authentication](#remote-control-couldnt-refresh-your-login) |
| `Claude.ai login expired` | [Authentication](#remote-control-couldnt-refresh-your-login) |
| `Claude.ai login was rejected — run /login, then /remote-control` | [Authentication](#remote-control-couldnt-refresh-your-login) |
| `OAuth token unavailable — run /login to restore Remote Control` | [Authentication](#remote-control-couldnt-refresh-your-login) |
| `Signed out of Claude — run /login, then /remote-control` | [Authentication](#remote-control-couldnt-refresh-your-login) |
| `Remote Control could not renew this computer's connection` | [Authentication](#remote-control-could-not-renew-this-computers-connection) |
| `signed-in claude.ai account or organization changed on this machine` / `Remote Control stopped because Claude Code on the computer running this session` | [Authentication](#remote-control-stopped-because-the-signed-in-account-changed) |
| `Remote Control stopped — the app running this session is now signed in to a different Claude account` | [Authentication](#remote-control-stopped-because-the-app-running-the-session-signed-out-or-switched-accounts) |
| `Remote Control stopped — the app running this session is signed out of Claude` | [Authentication](#remote-control-stopped-because-the-app-running-the-session-signed-out-or-switched-accounts) |
| `Couldn't verify your organization's policy for remote control` | [Troubleshoot Remote Control](/docs/en/remote-control#couldnt-verify-your-organizations-policy-for-remote-control) |
| `Remote Control didn't finish connecting` | [Start a Remote Control session](/docs/en/remote-control#start-a-remote-control-session) |
| `Remote Control is disabled by your organization's policy` | [Troubleshoot Remote Control](/docs/en/remote-control#remote-control-is-disabled-by-your-organizations-policy) |
| `Remote Control was turned off by your organization's policy` | [Troubleshoot Remote Control](/docs/en/remote-control#remote-control-was-turned-off-by-your-organizations-policy) |
| `Trusted devices now required — run /remote-control to start a new session` | [Troubleshoot Remote Control](/docs/en/remote-control#trusted-devices-now-required) |
| `Didn't start session <id>` followed by `(its folder was picked on claude.ai)`, or a session title that starts with `Couldn't start —` and mentions a picked folder | If the message or title names a fix, follow it. Otherwise, start a new session without picking a subfolder. |
| `Your organization requires Trusted Devices for Remote Control, but this device is not enrolled` | [Troubleshoot Remote Control](/docs/en/remote-control#your-organization-requires-trusted-devices-for-remote-control-but-this-device-is-not-enrolled) |
| `session expired for trusted-device check` / `Your session has expired for the trusted-device check` | [Troubleshoot Remote Control](/docs/en/remote-control#session-expired-for-trusted-device-check) |
| `Session failed: working folder not found:` | [Troubleshoot Remote Control](/docs/en/remote-control#working-folder-not-found) |
| `The program file this Remote Control started from is gone` | [Troubleshoot Remote Control](/docs/en/remote-control#program-file-is-gone) |
| `Session failed: program not found:` | [Troubleshoot Remote Control](/docs/en/remote-control#program-file-is-gone) |
| `Session failed: spawn error:` followed by an `ENOENT` message | [Troubleshoot Remote Control](/docs/en/remote-control#program-file-is-gone) |
| `Claude Code stopped because of a problem with your sign-in or organization settings`, in a Remote Control session | To find the problem, read the error after `Session failed:` in the terminal that runs `claude remote-control`. |
| `The answer was not the server's. A proxy may have answered in its place.` | Check that your proxy or network lets [`api.anthropic.com`](/docs/en/network-config#network-access-requirements) through, then run `claude remote-control` again. |
| `Remote Control disconnected:` followed by a reason that mentions a `share link` | [Remote Control](/docs/en/remote-control#what-connected-devices-see) |
| `may not be saved to your account`, after you change a push notification setting | To confirm that the change was saved, check the setting in the [Claude mobile app](/docs/en/remote-control#mobile-push-notifications). |
| `Remote Control doesn’t show this conversation’s earlier messages on your other devices` / `Earlier messages aren’t shown here because` | Read the earlier messages on the computer that runs the session. |
| `wasn’t run on your computer` / `weren’t run on your computer`, in a Remote Control session | Follow the fix in the message. |
| `OAuth token revoked` / `API Error: 401 OAuth` followed by `token has expired` | [Authentication](#oauth-token-revoked-or-expired) |
| `Failed to authenticate: OAuth token revoked` | [Authentication](#oauth-token-revoked-or-expired) |
| `Your account does not have access to Claude. Please login again or contact your administrator.` | [Authentication](#oauth-token-revoked-or-expired) |
| `API Error: 401 Invalid authentication credentials` | [Authentication](#api-error-401-invalid-authentication-credentials) |
| `Login expired · Please run /login` / `Login expired · Sign in again to continue` | [Authentication](#login-expired) |
| `Authentication error · This may be a temporary network issue` in a cloud session | Send your message again. |
| `login required — run /login` in agent view | If a message listed in this table follows it, use that row. Otherwise run `/login`. |
| `Warning: this sign-in` | [Check when a stored login ends](/docs/en/authentication#check-when-a-stored-login-ends) |
| `The browser can't return the sign-in to Claude Code automatically` | [Authentication](#couldnt-start-the-local-sign-in-listener) |
| `Couldn't start the local listener that receives the browser sign-in. Try again.` | [Authentication](#couldnt-start-the-local-sign-in-listener) |
| `The sign-in service couldn't finish signing you in (HTTP <status>)` | [Login and authentication](/docs/en/troubleshoot-install#login-and-authentication) |
| `Couldn't get an answer from the sign-in service` | [Network access requirements](/docs/en/network-config#network-access-requirements) |
| `Failed to start OAuth callback server` | [Authentication](#failed-to-start-oauth-callback-server) |
| `Claude login not accepted · Run /login, then try again` | [Authentication](#claude-login-not-accepted) |
| `Artifacts need a claude.ai login` | [Authentication](#artifacts-need-a-claude-ai-login) |
| `Your authentication token belongs to organization` | [Restrict login to your organization](/docs/en/authentication#restrict-login-to-your-organization) |
| `Not signed in to the Cloud gateway — run /login.` | [Authentication](#administrator-policy-requires-a-cloud-gateway-sign-in) |
| `Administrator policy requires a Cloud gateway sign-in on this machine` | [Authentication](#administrator-policy-requires-a-cloud-gateway-sign-in) |
| `Managed settings on this machine configure a Cloud gateway sign-in; run interactive /login to authenticate.` | [`claude auth login`](/docs/en/cli-reference#cli-commands) |
| `You chose an organization that is managed in Anthropic's Enterprise Admin Console` | [Turn on sign-in from Claude Code](https://claude.com/docs/third-party/claude-desktop/admin-console-claude-code#turn-on-sign-in-from-claude-code) |
| `The organization's settings won't apply on this computer` | [Which settings take priority](https://claude.com/docs/third-party/claude-desktop/admin-console-claude-code#which-settings-take-priority) |
| `no usable organization sign-in` / `no readable organization sign-in` / `Claude Code didn't start because your organization sign-in has ended` | [When a sign-in ends](https://claude.com/docs/third-party/claude-desktop/admin-console-claude-code#when-a-sign-in-ends) |
| `the session no longer runs under that sign-in` / `This Claude Code process ran under your organization` / `After a sign-in to your organization, only a new session sends requests` / `Claude Code needs to restart to use it` | [Log in to Claude Code](/docs/en/authentication#log-in-to-claude-code) |
| `This conversation ran under organization` / `This conversation ran under more than one organization` | [Log in to Claude Code](/docs/en/authentication#log-in-to-claude-code) |
| `This session belongs to another account, so nothing was sent` / `This session belongs to another account. Send a message to see your options.` | [Manage sessions](/docs/en/sessions#session-owner-dialog) |
| `Nothing was sent: the profile in use is now signed in to a different organization, workspace, or account` | [Manage sessions](/docs/en/sessions#session-owner-dialog) and [Anthropic profiles](/docs/en/authentication#anthropic-profiles-and-federation-credentials) |
| `Claude Code could not read the managed settings that apply to this computer, which may require a sign-in to Anthropic` | [`enforceAnthropicSignIn`](/docs/en/settings-reference#enforceanthropicsignin) |
| `This computer's managed settings require a sign-in to Anthropic` / `This computer's settings require a sign-in to Anthropic that this app cannot use` | [Require the sign-in](https://claude.com/docs/third-party/claude-desktop/admin-console-claude-code#require-the-sign-in-with-managed-settings) |
| `This computer's managed settings set the Microsoft Foundry key or token in use` / `This computer's managed settings could not be read, so the Microsoft Foundry key or token in use may be theirs` | [Managed settings that conflict with the console](https://claude.com/docs/third-party/claude-desktop/admin-console-claude-code-reference#managed-settings-that-conflict-with-the-console) |
| `Not logged in · Run /status for details` / `Run /status for details · API Error` / `no usable credential — see detail` | Run `/status` before `/login`. If you log in to another account with `/login`, you replace your [Enterprise Admin Console sign-in](/docs/en/authentication#log-in-to-claude-code). |
| `Failed to authenticate: OAuth session expired and could not be refreshed` | [Authentication](#login-expired) |
| `Programs started in a Claude app session can't use the app's sign-in` | Run `claude auth login` in a terminal on the machine where the `claude` command ran. |
| `Login reached its time limit · Please run /login` / `Failed to authenticate: this login reached its time limit` | [Authentication](#login-expired) |
| `Failed to authenticate: your claude.ai login expired` | [After the login expires](/docs/en/authentication#after-the-login-expires) |
| `claude.ai login ended · usage now billed to` / `Warning: the claude.ai login on this machine has ended` | [After the login expires](/docs/en/authentication#after-the-login-expires) |
| `To use your saved Claude Console sign-in instead` / `To use an API key instead` | [Switch to Console billing](/docs/en/authentication#switch-to-console-billing-after-your-login-expires) |
| `The refresh token in CLAUDE_CODE_OAUTH_REFRESH_TOKEN was used for this attempt` | Fix the refusal printed above it, then set [`CLAUDE_CODE_OAUTH_REFRESH_TOKEN`](/docs/en/env-vars#variables) to a new token. |
| `Couldn't finish logging out.` | Delete or empty the credentials file as the message says, then revoke your login if the message gives a link. |
| `Could not refresh your login because another Claude Code process is refreshing it` | [Authentication](#could-not-refresh-your-login) |
| `Failed to refresh OAuth token: another Claude Code process is refreshing it or exited mid-refresh` | [Authentication](#could-not-refresh-your-login) |
| `Could not refresh your login: the disk that holds the Claude Code config directory (~/.claude by default), or your disk quota on it, is full` | [Authentication](#could-not-refresh-your-login-disk-full) |
| `Failed to refresh OAuth token: the disk that holds the Claude Code config directory (~/.claude by default), or your disk quota on it, is full` | [Authentication](#could-not-refresh-your-login-disk-full) |
| `Your account is on hold and can't use Claude Code. View details or appeal: https://claude.ai/restricted` | [Authentication](#your-account-is-on-hold) |
| `This account is on hold and can't sign in` / `This Claude Design account is on hold` / `The account signed in to Claude Design is on hold` | Open the link in the message to view details or appeal. |
| `Your account is on hold and can't sign in to Claude Code. View details or appeal: https://claude.ai/restricted` | [Authentication](#your-account-is-on-hold) |
| `[ACTION REQUIRED] We've updated our Consumer Terms and Privacy Policy` / `[ACTION REQUIRED] An update to our Consumer Terms and Privacy Policy has taken effect` | Run `claude` or open the link, whichever the message names. If the message names an account, sign in to claude.ai as that account. |
| `Anthropic profile login expired · Re-authenticate your Anthropic profile` | [Authentication](#anthropic-profile-login-expired) |
| `Login expired · Run /login to sign in again, or re-authenticate your Anthropic profile` | [Authentication](#anthropic-profile-login-expired) |
| `Anthropic profile login expired · Run /login to use your claude.ai account instead, or re-authenticate the profile` | [Authentication](#anthropic-profile-login-expired) |
| `This sign-in isn't for an Anthropic Console account` / `Claude Code can't use the Anthropic Console sign-in saved on this computer` | [Sign in without an API key](/docs/en/authentication#sign-in-without-an-api-key) |
| `does not meet scope requirement user:profile` | [Authentication](#oauth-scope-requirement) |
| `Your organization requires an API key. Create one, or ask your admin.` | At the `/login` prompt, choose **Create an API key** from the [Console sign-in options](/docs/en/authentication#sign-in-without-an-api-key). |
| `claude.ai rejected the session token` / `session token rejected` | [Authentication](#claude-ai-rejected-the-session-token) |
| `MCP server "<name>" needs you to sign in again (run /mcp to re-authenticate)` | [Authentication](#mcp-server-needs-you-to-sign-in-again) |
| `rejected the credential from its headersHelper` / `rejected the Authorization header in its config` | [Authentication](#mcp-server-needs-you-to-sign-in-again) |
| `(check the helper, then start a new task or chat)` / `(update it, then start a new task or chat)` | [Authentication](#mcp-credential-rejected-in-cowork) |
| `MCP server "<name>" needs additional permissions (scope: "<scope>") — run /mcp to re-authenticate` | [Authentication](#mcp-server-needs-you-to-sign-in-again) |
| `MCP server "<name>" requires re-authorization (token expired)` | [Authentication](#mcp-server-needs-you-to-sign-in-again) |
| `Couldn't read the stored credentials for MCP server "<name>", so the request didn't run` | [Authentication](#couldnt-read-the-stored-credentials-for-mcp-server) |
| `A request to MCP server "<name>" was sent without your stored credentials` | [Authentication](#couldnt-read-the-stored-credentials-for-mcp-server) |
| `Couldn't remove the saved sign-in for "<name>"` / `Couldn't confirm the sign-out from "<name>"` | [Authenticate from the command line](/docs/en/mcp#authenticate-from-the-command-line) |
| `This server's URL is missing or not a valid URL, so sign-in can't start` | [Authentication](#mcp-server-url-is-missing-or-not-a-valid-url) |
| `This service doesn't accept sign-ins from Claude Code` / `Incompatible auth server: does not support dynamic client registration` | [Use pre-configured OAuth credentials](/docs/en/mcp#use-pre-configured-oauth-credentials) |
| `Issuer mismatch in authorization response (RFC 9207)` | [Authentication](#issuer-mismatch-in-authorization-response) |
| `Stopped an OAuth request` | [Authentication](#stopped-an-oauth-request) |
| `Refusing to send credentials to non-https token endpoint` / `from the MCP SDK for <server-url>` | [Authentication](#refusing-to-send-credentials-to-non-https-token-endpoint) |
| `Cloud gateway session expired — run /login to reconnect.` | [Authentication](#cloud-gateway-session-expired) |
| `Cloud gateway <url> no longer accepts this session` | [Authentication](#cloud-gateway-session-expired) |
| `Sign-in timed out while waiting for you to continue. Try again.` | [Authentication](#sign-in-timed-out-while-waiting-for-you-to-continue) |
| `AWS credentials expired or invalid` | [Authentication](#aws-credentials-expired-or-invalid) |
| `AWS authentication failed` | [Authentication](#aws-authentication-failed) |
| `Google Cloud credentials expired or invalid` | [Authentication](#google-cloud-credentials-expired-or-invalid) |
| `Google Cloud authentication failed` | [Authentication](#google-cloud-authentication-failed) |
| `Microsoft Foundry authentication failed` | [Authentication](#microsoft-foundry-authentication-failed) |
| `Gateway refused the request` | [Authentication](#gateway-refused-the-request) |
| `Could not load AWS credentials` / `Could not load Google Cloud credentials` | [Authentication](#could-not-load-aws-or-google-cloud-credentials) |
| `Could not load Azure credentials` | [Foundry credentials not loading](/docs/en/troubleshoot-install#bedrock-agent-platform-or-foundry-credentials-not-loading) |
| `AWS default-chain credential resolve timed out` | [Authentication](#aws-default-chain-credential-resolve-timed-out) |
| `Timed out after 60s waiting for AWS` | [Authentication](#bedrock-setup-verification-timed-out-waiting-for-aws) |
| `A request to AWS timed out. Check your network and proxy settings, then try again.` | [Authentication](#bedrock-setup-verification-timed-out-waiting-for-aws) |
| `Could not load the default credentials` on Google Cloud's Agent Platform | [Authentication](#could-not-load-aws-or-google-cloud-credentials) |
| `Unable to connect to API` | [Network](#unable-to-connect-to-api) |
| `Unable to connect to API (INVALID_PURPOSE)`, or `INVALID_PURPOSE` during setup or `/login` | [Network](#ssl-certificate-errors) |
| `Connection refused —` / `Can't reach the API server —` / `No internet route —` / `Couldn't connect through your proxy` / `Connection dropped`, each with an error code in parentheses | [Network](#unable-to-connect-to-api) |
| `Unable to connect to Anthropic services` during setup | [Network](#unable-to-connect-to-anthropic-services) |
| `Unable to verify organization for this sign-in` / `Claude Code's request was blocked before it reached Anthropic's API` | [Network access requirements](/docs/en/network-config#network-access-requirements), or [supported countries](https://www.anthropic.com/supported-countries) for a region limit |
| `Unable to fetch your privacy settings at this time` | [Privacy settings on claude.ai](https://claude.ai/settings/data-privacy-controls) |
| `Socket is closed` | [Network](#socket-is-closed) |
| `Waiting for API response · will retry in` | [Automatic retries](#automatic-retries), or [Network](#unable-to-connect-to-api) if it persists |
| `API returned an empty or malformed response` | [Network](#api-returned-an-empty-or-malformed-response) |
| `Streaming response ended before any complete data was received` | [Network](#streaming-response-ended-before-any-complete-data-was-received) |
| `Bedrock streaming response has content-type "..."; expected "application/vnd.amazon.eventstream"` | [Network](#bedrock-streaming-response-has-an-unexpected-content-type) |
| `Claude Code used only the certificates that it could read in full from the NODE_EXTRA_CA_CERTS file` / `Claude Code ignored all of the NODE_EXTRA_CA_CERTS file: it holds no certificate that Claude Code can read` | [Custom CA certificates](/docs/en/network-config#custom-ca-certificates) |
| `SSL certificate verification failed` | [Network](#ssl-certificate-errors) |
| `Self-signed certificate detected` | [Network](#ssl-certificate-errors) |
| `PERMITTED_VIOLATION` / `EXCLUDED_VIOLATION` / `NAME_CONSTRAINTS_WITHOUT_SANS` / `UNSUPPORTED_CONSTRAINT_TYPE` in an SSL certificate error | [Network](#ssl-certificate-errors) |
| `SSL certificate error (...)` during login or startup | [Network](#ssl-certificate-errors) |
| `unable to get local issuer certificate` | [Network](#ssl-certificate-errors) |
| `API Error: Request blocked before it reached Anthropic's API (HTTP 403)` | [Proxy configuration](/docs/en/network-config#proxy-configuration) if you use a proxy, or [supported countries](https://www.anthropic.com/supported-countries) for your region |
| `403` with `x-deny-reason: host_not_allowed` in a cloud session or cloud scheduled task | [Network](#host-not-allowed-in-a-cloud-session) |
| `Timed out connecting through the proxy` / `The proxy setting (HTTPS_PROXY or ALL_PROXY) is not an http or https URL` | [Proxy configuration](/docs/en/network-config#proxy-configuration) |
| `proxy refused the connection` | [Network](#the-proxy-refused-the-connection) |
| `403` with `GitHub GraphQL is not available from Claude Code sessions` in a cloud session | [GitHub proxy](/docs/en/cloud-environments#github-proxy) |
| `403` with `Access restricted by network policy. Contact IT Administrator.` in a cloud session or cloud scheduled task | [Fix blocked Claude API calls](/docs/en/cloud-environments#call-the-claude-api). Behind a [self-hosted Agent Proxy](/docs/en/self-hosted-agent-proxy), see [Claude API errors for programs in a session](/docs/en/self-hosted-agent-proxy-troubleshooting#claude-api-errors-for-programs-in-a-session). |
| `ENOTFOUND` with `In this cloud session a host fails to resolve like this` | [Network](#host-not-allowed-in-a-cloud-session) |
| `The cloud environments service returned an empty response` / `The cloud environments service returned a response in an unexpected format` | [Network](#the-cloud-environments-service-returned-an-empty-or-unexpected-response) |
| `Failed to fetch session from Sessions API: Failed to fetch session logs` | [Network](#failed-to-fetch-session-from-sessions-api) |
| `Couldn't load the history of cloud session` | [Network](#couldnt-load-the-history-of-cloud-session) |
| `Couldn't reconnect to your Remote Control session` | [Troubleshoot Remote Control](/docs/en/remote-control#couldnt-reconnect-to-your-remote-control-session) |
| `N sessions ended while this machine was offline — the environment was cleaned up on the server and can't be resumed.` | [Network](#sessions-ended-while-this-machine-was-offline) |
| `Couldn't share the transcript.` | [Network](#couldnt-share-the-transcript) |
| `Couldn't send feedback` | [Network](#couldnt-send-feedback) |
| `MCP server "<name>" connection timed out. Your computer went to sleep or its clock changed while connecting.` | [Network](#mcp-server-connection-timed-out-during-a-sleep-or-clock-change) |
| `Prompt is too long` / `Input is too long for requested model` | [Request errors](#prompt-is-too-long) |
| `Prompt is too long · automatic compaction failed:` | [Request errors](#prompt-is-too-long) |
| `Prompt is too long · this conversation is a single exchange` / `A single-exchange conversation cannot be compacted` | [Request errors](#prompt-is-too-long) |
| `Prompt is too long · the provider said:` | [Request errors](#prompt-is-too-long) |
| `Prompt is too long · compacted` / `Compacted, but the messages alone are still` / `Compacted, but nothing more can be compacted` | [Request errors](#prompt-is-too-long) |
| `Context limit reached · /compact or /clear to continue` | [Request errors](#prompt-is-too-long) |
| `Context limit reached · /clear to continue` | [Request errors](#prompt-is-too-long) |
| `Could not compact` | Run the command the message names. If it names none, fix any error it shows, then run `/compact`. |
| `capability_rejected: prompt_too_long` on a Claude apps gateway session | [Request errors](#prompt-is-too-long) |
| `Your message was too long to send to Claude in full, so it was saved to a file for Claude to read.` | Check that Claude's answer covers everything your message asked for. |
| `upstream rejected the request` / `request too large for this upstream` on a Claude apps gateway session | [Upstream error messages](/docs/en/claude-apps-gateway-config#upstream-error-messages) |
| `upstream rate limit exceeded` on a Claude apps gateway session | [Upstream error messages](/docs/en/claude-apps-gateway-config#upstream-error-messages) |
| `all upstreams failed (N attempted)` on a Claude apps gateway session | [Upstream error messages](/docs/en/claude-apps-gateway-config#upstream-error-messages) |
| `Claude Code may not be enabled for your organization` after a Claude apps gateway sign-in | [Claude apps gateway troubleshooting](/docs/en/claude-apps-gateway-deploy#troubleshooting) |
| `Context exceeds the ...-token limit by ... tokens` in `/context` output | [Request errors](#context-exceeds-the-token-limit) |
| `Request too large` | [Request errors](#request-too-large) |
| `Request too large for the API's 32MB request limit` | [Request errors](#request-too-large) |
| `Image was too large` | [Request errors](#image-was-too-large) |
| `API Error: an image in the conversation could not be processed and was removed` | [Request errors](#image-was-too-large) |
| `An image in the conversation exceeds the dimension limit for many-image requests` | [Request errors](#image-was-too-large) |
| `Unable to resize image` | [Request errors](#unable-to-resize-image) |
| `This model can’t read images. Switch models to use them.` | [Setting your model](/docs/en/model-config#setting-your-model) |
| `Request rejected as unprocessable by the model` | [Request errors](#request-rejected-as-unprocessable-by-the-model) |
| `PDF too large` / `PDF is password protected` / `pdftoppm is not installed` | [Request errors](#pdf-errors) |
| `Extra inputs are not permitted` | [Request errors](#extra-inputs-are-not-permitted) |
| `API Error: 400 ... tools.N.custom.input_schema: JSON schema is invalid` / `Property keys should match pattern` | [Request errors](#tool-input-schema-is-invalid) |
| `N tools left out` beside a server in `/mcp` / `Claude wasn't given N tools because the Anthropic API would reject their input schemas` | [Tools with invalid input schemas](/docs/en/mcp#tools-with-invalid-input-schemas) |
| `MCP tools exceed the API's limit` | [Configure tool search](/docs/en/mcp#configure-tool-search) |
| `Tool "mcp__<server>__<tool>" is not sent to Claude: its name has <N> characters and the API accepts at most 128` | [Request errors](#mcp-tool-name-over-128-characters) |
| `tools.N.custom.name: String should have at most 128 characters` | [Request errors](#mcp-tool-name-over-128-characters) |
| `tool_use.name: String should have at most 200 characters` | [Request errors](#tool-use-name-over-200-characters) |
| `There's an issue with the selected model` | [Request errors](#theres-an-issue-with-the-selected-model) |
| `The model ... is not available on your <provider> deployment` | Follow the fix in the message. |
| `Switched to <fallback> because <model> is not available` | [When a model is not available to your account](/docs/en/model-config#when-a-model-is-not-available-to-your-account) |
| `The requested model is not available from any serving location permitted for this request` | [Microsoft Foundry troubleshooting](/docs/en/microsoft-foundry#troubleshooting) |
| `<model> would run outside your AWS region` | [When a default model would run outside your region](/docs/en/amazon-bedrock#when-a-default-model-would-run-outside-your-region) |
| `Model ... is not a recognized model id` | [Request errors](#model-is-not-a-recognized-model-id) |
| `Model ... not found` | [Request errors](#model-not-found) |
| `Couldn't confirm model ... with the API` | [Request errors](#couldnt-confirm-model-with-the-api) |
| `API error: ... · model not changed` | [Request errors](#api-error-model-not-changed) |
| `Claude Opus is not available with the Claude Pro plan` | [Request errors](#claude-opus-is-not-available-with-the-claude-pro-plan) |
| `Auto mode needs a newer version of Claude Code` | [Request errors](#auto-mode-needs-a-newer-version-of-claude-code) |
| `Claude Code ... does not support this model; version ... or newer is required` | [Request errors](#claude-code-does-not-support-this-model) |
| `Claude Code ... or later is required for your organization` | [Request errors](#claude-code-does-not-support-this-model) |
| `Not supported in this version of Claude Code` | [Version requirements under Model aliases](/docs/en/model-config#model-aliases) |
| `Claude Code ... is older than the minimum version required by your organization's policy` | [Request errors](#claude-code-does-not-support-this-model) |
| `Model ... is restricted by your organization's settings` | [Request errors](#model-is-restricted-by-your-organizations-settings) |
| `Model ... is not available. Your organization restricts model selection.` | [Request errors](#model-is-restricted-by-your-organizations-settings) |
| `In order to access this model, your organization or workspace must have data retention enabled` | [Switch to a model available under ZDR](/docs/en/zero-data-retention#switch-to-a-model-available-under-zdr) |
| `data retention mode ... is not available for this model` | [Data retention on Amazon Bedrock](/docs/en/amazon-bedrock#data-retention-on-amazon-bedrock) |
| `Access to this model requires data sharing to be enabled` | [Data sharing on Agent Platform](/docs/en/google-vertex-ai#data-sharing-on-agent-platform) |
| `Couldn't check whether your account can use this model` | [Setting your model](/docs/en/model-config#setting-your-model) |
| `1M context is turned off` | [`CLAUDE_CODE_DISABLE_1M_CONTEXT` variable](/docs/en/model-config#turn-off-1m-context) |
| `Can't switch to the default model` | [Request errors](#cant-switch-to-the-default-model) |
| `Switched back to ...` with `... is not available to you` | [Claude Code switches back after you pick a model](/docs/en/model-config#claude-code-switches-back-after-you-pick-a-model) |
| `Model switch ... blocked by a PreModelSwitch hook` | [Request errors](#model-switch-was-blocked-by-a-premodelswitch-hook) |
| `couldn't save it as your default` / `couldn't confirm it was saved as your default` | [Request errors](#couldnt-save-it-as-your-default) |
| `Advisor is deprecated` / `Advisor turned off` / `The advisor is turned off` | [Advisor tool](/docs/en/advisor) |
| `is less capable than the current main model` / `Advisor will not activate on the main model` / `cannot advise` | [Request errors](#advisor-is-less-capable-than-the-current-main-model) |
| `<model> runs at standard speed · /fast switches to <model>` / `Staying on <model> for fast mode` | [Opus 5.6 and fast mode](/docs/en/fast-mode#opus-5-6-and-fast-mode) |
| `Fast mode needs Vertex region` | [Use fast mode on Agent Platform](/docs/en/fast-mode#use-fast-mode-on-agent-platform) |
| `thinking.type.enabled is not supported for this model` | [Request errors](#thinking-type-enabled-is-not-supported-for-this-model) |
| `Effort '<level>' isn't available with thinking turned off on this model` | [Request errors](#effort-isnt-available-with-thinking-turned-off) |
| `effort '<level>' is not supported when thinking is disabled` | [Request errors](#effort-isnt-available-with-thinking-turned-off) |
| `API Error: 400 Invalid effort level` / `Your organization limits effort for <model>, so Claude Code is using '<level>' instead of '<level>'` | [Organization effort limits](/docs/en/model-config#organization-effort-limits) |
| ``'claude-opus-4-8' does not support the `speed` parameter`` | [Fast mode](/docs/en/fast-mode) |
| `max_tokens must be greater than thinking.budget_tokens` | [Request errors](#thinking-budget-exceeds-output-limit) |
| `Claude's response exceeded the ... output token maximum` | [Request errors](#response-exceeded-the-output-token-maximum) |
| `The last attempt reached the limit while still thinking` | Lower the [effort level](/docs/en/model-config#adjust-effort-level). |
| `API Error: 400 due to tool use concurrency issues` | [Request errors](#tool-use-or-thinking-block-mismatch) |
| `API Error: 400 orphaned tool_result in conversation history` | [Request errors](#tool-use-or-thinking-block-mismatch) |
| `API Error: 400 duplicate tool_use ID in conversation history` | [Request errors](#tool-use-or-thinking-block-mismatch) |
| `Invalid data in redacted_thinking block` | [Request errors](#invalid-data-in-redacted-thinking-block) |
| `Opus 5.6 has stronger safeguards that can block biology research` | [Setting your model](/docs/en/model-config#setting-your-model) |
| `Claude can't use thinking from another organization` | [Preserved thinking](https://platform.claude.com/docs/en/build-with-claude/preserved-thinking#account-bound-thinking) |
| `If other sessions work and this one keeps failing, start a new session` | [Retry unchanged, then without earlier thinking](/docs/en/llm-gateway-protocol#retry-unchanged-then-without-earlier-thinking), on the LLM gateway protocol page |
| `[Unsupported tool content removed]` | [Request errors](#unsupported-tool-content-removed) |
| `role 'system' must precede an 'assistant' message` | [Request errors](#role-system-must-precede-an-assistant-message) |
| `Invalid encrypted_content in search_result block` / `Invalid encrypted_index in text block` / `Failed to decrypt web search result content` | [Request errors](#invalid-encrypted-content-in-search-result-block) |
| `Invalid encrypted_stdout in encrypted_code_execution_result block` | [Request errors](#invalid-encrypted-content-in-search-result-block) |
| `server_tool_use.name: Input should be` on every turn of a resumed session | [Request errors](#unsupported-tool-content-removed) |
| `<model> can't help with this. Start a new session to continue` | [Request errors](#usage-policy-refusal) |
| `Claude Code is unable to respond to this request, which appears to violate our Usage Policy` | [Request errors](#usage-policy-refusal) |
| `<model>'s safeguards flagged this message` | [Request errors](#safety-measures-flagged-a-cybersecurity-topic) |
| `<model>'s safeguards flagged this session` | [Request errors](#safety-measures-flagged-a-cybersecurity-topic) |
| `<model>'s cryptanalysis safeguards flagged this message` | [Fallback for cryptanalysis flags](/docs/en/model-config#fallback-for-cryptanalysis-flags) |
| `The Cyber Verification Program is not available with the data retention setting of this session` | [Cyber Verification Program](https://support.claude.com/en/articles/14604842-real-time-cyber-safeguards-on-claude) |
| `<model>'s safeguards flagged an image in this session` / `The flag was for an image.` | Follow the fix in the message. |
| `<model> has safety measures that flagged this message for a cybersecurity topic` | [Request errors](#safety-measures-flagged-a-cybersecurity-topic) |
| `` Details: `[reasoning_extraction]` `` | [Request errors](#safeguards-flagged-a-request-for-claudes-reasoning) |
| `` Details: `[cryptanalysis]` `` | [Model configuration](/docs/en/model-config#fallback-for-cryptanalysis-flags) |
| `API Error: Output blocked by content filtering policy` | [Request errors](#output-blocked-by-content-filtering-policy) |
| `Installation was killed before it could finish (exit code 137)` | [Troubleshoot installation and login](/docs/en/troubleshoot-install#installation-was-killed-before-it-could-finish) |
| `The connection dropped while downloading the update` | [Troubleshoot installation and login](/docs/en/troubleshoot-install#the-connection-dropped-while-downloading-the-update) |
| `Download timed out: exceeded the total deadline` | [Troubleshoot installation and login](/docs/en/troubleshoot-install#the-connection-dropped-while-downloading-the-update) |
| `Release verification failed for Claude Code <version> (<reason>). The update was not installed.` | [Troubleshoot installation and login](/docs/en/troubleshoot-install#release-verification-failed) |
| `Auto-update failed · Run claude doctor` | [Troubleshoot installation and login](/docs/en/troubleshoot-install#auto-update-failed) |
| `--bg and --print conflict` | [Command-line errors](#conflict-between-bg-and-print) |
| `Couldn't tell whether --bg is a flag or text here, so nothing was started` | [Command-line errors](#couldnt-tell-whether-bg-is-a-flag-or-text) |
| `Error: Cannot use both --append-subagent-system-prompt and --append-subagent-system-prompt-file. Please use only one.` | [Command-line errors](#conflict-between-a-system-prompt-flag-and-its-file-form) |
| `Error: bypassPermissions not supported in restricted mode` | [Restricted mode](/docs/en/permission-modes#restricted-mode-refuses-bypasspermissions) |
| `Session was started with bypass permissions, so plan mode won't ask before most edits or commands` | [Plan mode](/docs/en/permission-modes#analyze-before-you-edit-with-plan-mode) |
| `Cloud sessions cannot be created from a --restricted session` | [Command-line errors](#cloud-sessions-cannot-be-created-from-a-restricted-session) |
| `--fork-session can't fork a cloud session, so nothing was opened or sent` | [Errors when sending to a cloud session](/docs/en/claude-code-on-the-web#errors-when-sending-to-a-cloud-session) |
| `Cloud sessions are disabled by your organization's policy` | [Command-line errors](#cloud-sessions-are-disabled-by-your-organizations-policy) |
| `Cloud sessions use your claude.ai login`, at the end of a policy denial that names a credential | [Command-line errors](#cloud-sessions-use-your-claude-ai-login) |
| `Couldn't verify your organization's policy for cloud sessions` | [Command-line errors](#couldnt-verify-your-organizations-policy-for-cloud-sessions) |
| `Cloud sessions aren't available:` followed by why your organization's policy couldn't be loaded | [Command-line errors](#couldnt-verify-your-organizations-policy-for-cloud-sessions) |
| `Branch '<branch>' was not checked out` | [Teleport requirements](/docs/en/claude-code-on-the-web#teleport-requirements) |
| `Loaded from the session's last compaction, so the messages it summarized aren't here.` | [Continue a cloud session in your terminal](/docs/en/claude-code-on-the-web#from-cloud-to-terminal) |
| `Cloud sessions aren't available with this Console sign-in. They need a claude.ai sign-in.` | [Unable to get organization UUID](/docs/en/claude-code-on-the-web#unable-to-get-organization-uuid) |
| `Cloud sessions need a claude.ai sign-in` | [Unable to get organization UUID](/docs/en/claude-code-on-the-web#unable-to-get-organization-uuid) |
| `Work in this session that isn’t pushed can be lost soon` / `Files in this session can be lost soon` | [Environment expired](/docs/en/claude-code-on-the-web#environment-expired) |
| `Nothing was stashed: "<path>" is now a folder in place of a tracked file or link` / `are now folders in place of tracked files or links` | [Command-line errors](#nothing-was-stashed-because-a-folder-replaced-a-tracked-file) |
| `Nothing was stashed: this checkout has a MERGE_AUTOSTASH record` / `Nothing was stashed: refs/stash is set, but git lists no stash entries` / `the stash list holds something /teleport did not put there` | [Teleport requirements](/docs/en/claude-code-on-the-web#teleport-requirements) |
| `Error: --json-schema is not a valid JSON Schema` | [Command-line errors](#the-json-schema-value-is-not-a-valid-json-schema) |
| `Error: Invalid --agents configuration:` | [Command-line errors](#invalid-agents-configuration) |
| `Error: --agents takes a JSON object, or a file path only with --print (-p)` | [Command-line errors](#invalid-agents-configuration) |
| `Error: --agents file not found` | [Command-line errors](#invalid-agents-configuration) |
| `Error: Settings file exceeds the 2MiB limit` | [Command-line errors](#settings-file-exceeds-the-2mib-limit) |
| `Configuration error in` | [Command-line errors](#configuration-error-in-claude-json) |
| `Restored <path> from <backup>` / `Claude Code couldn't restore <path>, so this run uses a backup` | [`CLAUDE_CODE_RESTORE_CONFIG_FROM_BACKUP`](/docs/en/env-vars), [Command-line errors](#configuration-error-in-claude-json) |
| `Claude configuration file at <path> was empty and no backup holds anything: starting with defaults.` | [Command-line errors](#claude-configuration-file-was-empty) |
| `The current directory no longer exists (it was deleted or moved)` / `Can't read the current directory` | [Command-line errors](#the-current-directory-no-longer-exists) |
| `Temp directory <dir> ... Refusing to use it` / `Claude Code's temporary directory <dir> could not be created` | [Command-line errors](#temp-directory-refused-or-cannot-be-created) |
| `ENOSPC: no space left on device, mkdir '<dir>'` | [Command-line errors](#temp-directory-refused-or-cannot-be-created) |
| `Error: Claude Code could not save ... because the disk is full (ENOSPC)` / `because your disk quota is used up (EDQUOT)` | [Command-line errors](#could-not-save-because-the-disk-is-full) |
| `couldn't be resolved to a real location, so its skills, commands, and agents weren't loaded` | [Command-line errors](#directory-couldnt-be-resolved-to-a-real-location) |
| `Error: Workspace not trusted` when starting Remote Control | [Command-line errors](#workspace-not-trusted-when-starting-remote-control) |
| `Error: Workspace not trusted` when running `claude ultrareview` | [Command-line errors](#workspace-not-trusted-when-running-claude-ultrareview) |
| `Ultrareview could not launch` | Read the reason after the colon. For a sign-in, plan, or provider reason, see [Ultrareview requirements](/docs/en/ultrareview#requirements). |
| `Ultrareview did not start` | [Command-line errors](#ultrareview-did-not-start) |
| `Remote Control did not start: "<question>" got no answer` | [Command-line errors](#remote-control-did-not-start-got-no-answer) |
| `` `<flag>` before `remote-control` is not carried over to the sessions Remote Control starts `` | [Command-line errors](#not-carried-over-to-the-sessions-remote-control-starts) |
| `Remote Control did not start, because sessions would skip part or all of the --settings file` | [Command-line errors](#remote-control-did-not-start-because-of-the-settings-file) |
| `The settings file <file> has changed since Remote Control started, so this session did not start` | [Command-line errors](#settings-file-changed-since-remote-control-started) |
| `Session <id> was archived. Starting a new session instead.` | [Resume sessions after stopping the server](/docs/en/remote-control#resume-sessions-after-stopping-the-server) |
| `--sandbox is not supported by claude remote-control` / `--no-sandbox is not supported by claude remote-control` | [Command-line errors](#sandbox-is-not-supported-by-claude-remote-control) |
| `Stopping Remote Control: lost its input or output (<error>)` | [Resume sessions after stopping the server](/docs/en/remote-control#resume-sessions-after-stopping-the-server) |
| `` `claude import` is not yet available in this build `` | [Command-line errors](#claude-import-is-not-yet-available-in-this-build) |
| `Could not read Claude Code config` | [Command-line errors](#could-not-read-claude-code-config) |
| `Could not import <server>: <reason>` | [Command-line errors](#could-not-import-a-server-from-claude-desktop) |
| `Cannot add MCP server to scope: managed` | [Command-line errors](#cannot-add-mcp-server-to-the-managed-scope) |
| `Cannot add MCP server: your organization's managed settings allow only MCP servers that plugins provide` | [Command-line errors](#cannot-add-mcp-server-when-managed-settings-allow-only-plugin-servers) |
| `is Anthropic-hosted and doesn't support local OAuth` | [Command-line errors](#anthropic-hosted-and-doesnt-support-local-oauth) |
| `Can't add to .mcp.json: it lists servers at the top level` | Move the servers under an `mcpServers` key, as in the [project-scope format](/docs/en/mcp#project-scope). |
| `Can't read .mcp.json: it isn't a regular file or is larger than 2097152 bytes` | [Command-line errors](#cant-read-mcp-json) |
| `Invalid configuration: <problem>`, from `claude mcp add-json` | [Add MCP servers from JSON configuration](/docs/en/mcp#add-mcp-servers-from-json-configuration) |
| `MCP server "<name>" was not saved to` / `was not removed from` | [Command-line errors](#mcp-server-was-not-saved-or-removed) |
| `"command" must be a non-empty string` / `"args" must be an array of strings` / `A remote server needs a "url" string` / `A "url" needs "type": "http" or "sse"` / `Unsupported "type"`, from the Agent SDK's `setMcpServers()` method | [`McpServerConfig` type](/docs/en/agent-sdk/typescript#mcpserverconfig) |
| `MCP server "<name>" may not have been saved` / `may not have been removed` | [Command-line errors](#mcp-server-may-not-have-been-saved-or-removed) |
| `Names that start with "claude.ai " are claude.ai connectors, which Claude Code can't remove` / `claude.ai connector, Claude Code can't remove it` | [Disable claude.ai connectors](/docs/en/mcp#disable-claude-ai-connectors) |
| `Server rejected the Authorization header minted by the configured headersHelper` | [Command-line errors](#server-rejected-the-authorization-header-minted-by-the-configured-headershelper) |
| `This server (Java MCP SDK 0.17.0 or older) rejected Claude Code's elicitation capability` | [Command-line errors](#mcp-server-rejected-the-elicitation-capability) |
| `Error: MCP tool <name> (passed via --permission-prompt-tool) not found` | [Command-line errors](#mcp-permission-prompt-tool-not-found) |
| `OAuth callback port <port> is already in use — another process may be holding it` | [Command-line errors](#oauth-callback-port-is-already-in-use) |
| `No available ports for OAuth redirect` | [Command-line errors](#no-available-ports-for-oauth-redirect) |
| `Shell command failed for pattern "..."`, from `/security-review` or any skill that injects dynamic context | [Command-line errors](#security-review-fails-without-origin-head) |
| `Shell command permission check failed for pattern "..."`, from a skill that injects dynamic context | [Command-line errors](#security-review-fails-without-origin-head) |
| ``Couldn't run `<command>` for <name>. This folder or one above it looks like a bare git repository that may not be yours``, from a skill that injects dynamic context | [Permission checks on injected commands](/docs/en/skills#permission-checks-on-injected-commands) |
| ``Couldn't run `<command>` for <name>. A file named HEAD or .git in this folder or one above it may not be yours``, from a skill that injects dynamic context | [Permission checks on injected commands](/docs/en/skills#permission-checks-on-injected-commands) |
| `Not run in /<name>` / `Ran anyway in /<name>` / `[not run: blocked by hook`, from `/security-review` or a skill that injects dynamic context | [PreSkillShellCommand decision control](/docs/en/hooks#preskillshellcommand-decision-control) |
| ``Skill <name> requires bash (`shell: bash` in frontmatter) but Git Bash was not found`` | [Command-line errors](#security-review-fails-without-origin-head) |
| `didn't run a shell command that reads piped text`, from a skill or command | Pipe nothing in, and type only arguments you trust after the command name: `claude -p "/<name> <arguments>"`. |
| `No shell command in <name> was run, because the <tool> tool does not accept one of them` | [Command-line errors](#no-shell-command-was-run) |
| `This skill, command or hook and the arguments filled into it add up to more than 4,000,000 characters` | [Command-line errors](#skill-command-or-hook-over-the-4000000-character-limit) |
| `Input must be provided either through stdin or as a prompt argument when using --print` | [Command-line errors](#input-must-be-provided-when-using-print) |
| `Claude Code can't show a prompt here: stdout and stderr are both piped or redirected`, from `claude purge` | [Clear local data](/docs/en/claude-directory#clear-local-data) |
| `Claude Code can't read the keyboard here: stdin is not a terminal` | [Command-line errors](#claude-code-cant-read-the-keyboard-here) |
| `Claude Code can't prompt here: stdin and stdout are both piped or redirected`, from `claude purge` | [Clear local data](/docs/en/claude-directory#clear-local-data) |
| `Couldn't delete 1 item` / `Couldn't delete <N> items`, from `claude purge` | [Finish a failed `claude purge`](/docs/en/claude-directory#finish-a-failed-claude-purge) |
| `Sessions stay for a folder with a similar name`, from `claude purge` | Run [`claude purge <path>`](/docs/en/claude-directory#clear-local-data) on the folder named in the message only if that folder is this project's old path. |
| `Transcripts stay for sessions in <path>` / `Transcripts may stay for any git worktrees`, from `claude purge` | Check that each worktree belongs to this project, then run [`claude purge <path>`](/docs/en/claude-directory#clear-local-data) on it. |
| `Git would use a repository that Claude Code cannot match to this project or to one you trusted` / `Claude Code cannot tell which repository git would use here` / `This project's git repository isn't trusted` | [Workspace trust](/docs/en/permissions#project-allow-rules-and-workspace-trust) |
| `git could write through a symbolic link in it` | If you made `.git/index` or an entry in `.git/objects` a symlink, replace it with a copy of its target. |
| `Error: Input contained only whitespace` | [Command-line errors](#input-contained-only-whitespace) |
| `Blank prompt — the message was only whitespace, so nothing was sent to the model.` | [Command-line errors](#input-contained-only-whitespace) |
| `Error: stream-json input carried over 256M characters with no newline` | [Command-line errors](#stream-json-input-carried-over-256m-characters-with-no-newline) |
| `Skill "<name>" is disabled via disableBundledSkills` / `Workflow "<name>" is disabled via disableBundledSkills` | [`disableBundledSkills`](/docs/en/settings-reference#disablebundledskills) |
| `Unknown command: /<name>`, with or without a `Did you mean` suggestion | [Command-line errors](#unknown-command) |
| `/<name> needs a Claude subscription` | [Authentication precedence](/docs/en/authentication#authentication-precedence) |
| `/<name> isn't available with <provider>` | [Feature availability](/docs/en/feature-availability#availability-by-model-provider) |
| `/<name> isn't available while <VARIABLE> is set` | [Environment variables](/docs/en/env-vars#variables) |
| `Diff is too large for ultrareview` / `PR #<N> is too large for ultrareview` | [Command-line errors](#diff-is-too-large-for-ultrareview) |
| `Could not find merge-base with <branch>` | [Command-line errors](#could-not-find-merge-base-with-the-base-branch) |
| `Your checkout has no branches (detached HEAD only)` | [Command-line errors](#your-checkout-has-no-branches) |
| `but its shell has moved to`, from `/code-review ultra` or `/ultrareview` | Start a new session in the repository you want reviewed. |
| `/big-bets needs auto mode` | [Auto mode](/docs/en/permission-modes#eliminate-prompts-with-auto-mode) |
| `/big-bets isn't available on your plan` / `/big-bets isn't available on Standard seats` / `/big-bets isn't available for your account yet` / `/big-bets needs a Max, Ultra, or Enterprise plan, or a Premium Team seat` | [Find high-value work with `/big-bets`](/docs/en/claude-code-on-the-web#big-bets) |
| `Ask your admin to turn on /big-bets` | [Find high-value work with `/big-bets`](/docs/en/claude-code-on-the-web#big-bets) |
| `Your organization doesn’t allow this upload`, from `/big-bets` | [Your organization doesn't allow this upload](/docs/en/claude-code-on-the-web#organization-doesnt-allow-this-upload) |
| `/big-bets couldn’t start` / `/big-bets seems to have stopped` / `/big-bets ended without a results link` | [Find high-value work with `/big-bets`](/docs/en/claude-code-on-the-web#big-bets) |
| `Ultrareview clones <owner>/<repo> in the cloud with the GitHub account connected to your Claude account, and none is connected` | [Command-line errors](#no-github-account-is-connected-to-your-claude-account) |
| `Your connected GitHub account can't see <owner>/<repo>` | [Command-line errors](#your-connected-github-account-cant-see-the-repository) |
| `The GitHub App preflight failed transiently (network or service hiccup) — retry in a moment to start from GitHub instead` | [Command-line errors](#the-github-app-preflight-failed-transiently) |
| `Not uploading this working tree` with `follow that setting` | [Command-line errors](#the-repository-upload-cant-follow-a-git-setting) |
| `Not uploading this working tree` with another cause / `Git will not work in this checkout because its folder, or the .git in it, belongs to another user` | [Send local repositories without GitHub](/docs/en/claude-code-on-the-web#send-local-repositories-without-github) |
| `GitHub isn't connected to your Claude account, so this repository can't be cloned in the cloud` | [Command-line errors](#github-isnt-connected-to-your-claude-account) |
| `Your GitHub organization has an IP allowlist that is blocking Claude` | [Command-line errors](#a-github-organization-policy-is-blocking-claude) |
| `Your GitHub organization requires single sign-on` | [Command-line errors](#a-github-organization-policy-is-blocking-claude) |
| `Your GitHub organization's identity provider (Microsoft Entra ID) has a Conditional Access policy that is blocking Claude` | [Command-line errors](#a-github-organization-policy-is-blocking-claude) |
| `Single sign-on authorization needed` | [Command-line errors](#single-sign-on-authorization-needed) |
| `Couldn't resume the session`, from the `claude --resume` picker | [Command-line errors](#failed-to-resume-the-conversation) |
| `Failed to resume the conversation` / `Failed to resume conversation` | [Command-line errors](#failed-to-resume-the-conversation) |
| `No conversation found with session ID: <session-id>` | [Command-line errors](#no-conversation-found-with-the-session-id) |
| `This conversation is also open in` followed by `can't see each other's work` | [Branch a session](/docs/en/sessions#branch-a-session) |
| `The original session is still open and keeps its goal` | [Keep Claude working toward a goal](/docs/en/goal) |
| `Every session you can continue here is archived` | [Archive a session](/docs/en/sessions#archive-a-session) |
| `Windows reported an error (EBADF) when Claude Code read this session's transcript file` | [Command-line errors](#windows-reported-an-error-ebadf) |
| `Failed to resolve base branch "HEAD"` / `Failed to resolve HEAD in <folder>` | [Run parallel sessions with worktrees](/docs/en/common-workflows#run-parallel-sessions-with-worktrees) |
| `points to a bare repository` | [Manage worktrees manually](/docs/en/worktrees#manage-worktrees-manually) |
| `Cannot switch renderers in this session` | [Command-line errors](#cannot-switch-renderers-in-this-session) |
| `Cannot switch renderers while work is running in the background` | [Command-line errors](#cannot-switch-renderers-in-this-session) |
| `Can't restart while work is running in the background` | [Command-line errors](#cant-restart-while-work-is-running-or-remote-control-is-connected) |
| `Can't restart while Remote Control is connected. To use the installed version, exit and start Claude Code again, then run /resume.` | [Command-line errors](#cant-restart-while-work-is-running-or-remote-control-is-connected) |
| `Claude Code couldn't restart` | [Command-line errors](#claude-code-couldnt-restart) |
| `Command failed with ENOENT: <command>` with `Executable not found in $PATH` | Install the missing program, or add its folder to your `PATH`. Then start Claude Code again from a shell that finds the program |
| `Couldn't open Claude Desktop` | [Command-line errors](#couldnt-open-claude-desktop) |
| `Failed to open Claude Desktop. Please try opening it manually.` | [Command-line errors](#couldnt-open-claude-desktop) |
| `Couldn't read your Zed keymap` / `Couldn't back up your Zed keymap` / `Couldn't update your Zed keymap` / `Your Zed keymap is a symbolic link` | [Command-line errors](#terminal-setup-left-your-zed-keymap-unchanged) |
| `Your Zed keymap isn't a readable list of keybindings` | [Command-line errors](#terminal-setup-left-your-zed-keymap-unchanged) |
| `--desktop requires signing in with a Claude account` | [Coming from the CLI?](/docs/en/desktop#coming-from-the-cli) |
| `Skill usage reports are not available on this connection.` | [Command-line errors](#skill-usage-reports-are-not-available-on-this-connection) |
| `Custom output styles can't be selected over Remote Control or from a relayed message` | [Command-line errors](#custom-output-styles-cant-be-selected-over-remote-control) |
| `didn’t start. To run it, type it yourself` / `/subtask only runs when you type it yourself in this session` | Type the command yourself in the terminal or the Claude mobile app. See [Remote Control limitations](/docs/en/remote-control#limitations). |
| `/plan didn't start. Type it yourself in a session that only your account can send to`, in a cloud session | Start a new session at [claude.ai/code](https://claude.ai/code) and type `/plan` there. |
| `Output styles are saved to local settings (.claude/settings.local.json), which this session doesn't load` | [Command-line errors](#output-styles-are-saved-to-local-settings-which-this-session-doesnt-load) |
| `/recap only runs when you ask for it yourself in this session` | [Command-line errors](#recap-only-runs-when-you-ask-for-it-yourself) |
| `/feedback is disabled by your organization's policy`, or the same for `/bug` or `/share` | [Command-line errors](#feedback-is-disabled-by-your-organizations-policy) |
| `this computer's history stays with an organization's sign-in` | Unset any other [credential or cloud provider setting](/docs/en/authentication#authentication-precedence) and any [gateway](/docs/en/gateways) setting. Then sign in to the Claude Enterprise organization whose policy caused the message. |
| `Couldn't read loop.md` | [Customize the default prompt with loop.md](/docs/en/scheduled-tasks#customize-the-default-prompt-with-loop-md) |
| `Sandbox settings not changed: <path> couldn't be updated` | [Troubleshoot Bash sandboxing](/docs/en/sandbox-troubleshooting#sandbox-settings-not-changed) |
| `Voice mode is turned off by` / `Voice mode is turned on by` | [Settings precedence](/docs/en/settings#settings-precedence) |
| `This command didn't run. To install or manage plugins and marketplaces` | **VS Code** tab under [Install a plugin](/docs/en/plugins/install#install-a-plugin) |
| `` `plugin eval` is currently in early access `` / `` `plugin eval` is currently unavailable `` | [Plugin errors](#plugin-eval-is-currently-in-early-access) |
| `credential store on this machine holds a symbolic link inside it` | [Grant tools](/docs/en/plugin-evals#grant-tools) |
| `cannot be disallowed`, from `claude plugin eval` | Use a built-in tool's [exact name](/docs/en/plugin-evals#disallow-tools), and [put the target before `--disallow-tools`](/docs/en/plugin-evals#choose-what-to-evaluate) |
| `cannot be evaluated where sessions load it` | [Test plugins with evals](/docs/en/plugin-evals#cannot-be-evaluated-where-sessions-load-it) |
| `--output-dir was given an empty path` | [Command options](/docs/en/plugin-evals#command-options) |
| `Marketplace "<name>" is registered from an untrusted source` | [Plugin errors](#marketplace-is-registered-from-an-untrusted-source) |
| `Claude Code refuses the marketplace name "<name>"` | [Plugin errors](#claude-code-refuses-the-marketplace-name) |
| `Marketplace name impersonates an official Anthropic/Claude marketplace` | [Plugin errors](#claude-code-refuses-the-marketplace-name) |
| `Can't use the marketplace name "<name>"` | [Reserved names](/docs/en/plugins/marketplace-reference#reserved-names) |
| `Marketplace "<name>" is already added from a different source` | [Plugin errors](#marketplace-is-already-added-from-a-different-source) |
| `"<name>" is another spelling of "<reserved>", a reserved marketplace name` | [Plugin errors](#marketplace-name-is-another-spelling-of-a-reserved-name) |
| `Cannot add marketplace "<name>": Claude Code cannot install plugins from a marketplace with this name` | [Plugin troubleshooting](/docs/en/plugins/troubleshooting#cannot-install-plugins-from-a-marketplace-with-this-name) |
| `Cannot add marketplace "<name>": Claude Code reserves this name and cannot register a marketplace under it` | [Plugin troubleshooting](/docs/en/plugins/troubleshooting#claude-code-reserves-this-name) |
| `Marketplace "<name>" is added but ignored` | [Plugin troubleshooting](/docs/en/plugins/troubleshooting#marketplace-is-added-but-ignored) |
| `Marketplace "<name>", which managed settings declare, stands from another source and cannot be taken back while its declared source is unreachable` | [Plugin troubleshooting](/docs/en/plugins/troubleshooting#marketplace-cannot-be-taken-back-while-its-declared-source-is-unreachable) |
| `The list of installed plugins (installed_plugins.json) could not be read, so marketplace "<name>", which managed settings declare, cannot be taken back from another source` | [Plugin troubleshooting](/docs/en/plugins/troubleshooting#installed-plugins-could-not-be-read-so-marketplace-cannot-be-taken-back) |
| `Marketplace "<name>" is registered but was refused (see the debug log)` | [Plugin troubleshooting](/docs/en/plugins/troubleshooting#marketplace-is-added-but-ignored) |
| `Fetching the marketplace from GitHub failed on both attempts` | [Plugin troubleshooting](/docs/en/plugins/troubleshooting#fetching-the-marketplace-from-github-failed-on-both-attempts) |
| `SSH not configured, cloning via HTTPS` | [Plugin troubleshooting](/docs/en/plugins/troubleshooting#ssh-not-configured-cloning-via-https) |
| `The retry over SSH failed too` | [Plugin troubleshooting](/docs/en/plugins/troubleshooting#ssh-authentication-failed-or-https-authentication-failed) |
| `references ${user_config.*} in a shell-form command` | [Plugin errors](#plugin-command-references-user-config) |
| `Monitor "<name>" from plugin <plugin> references ${user_config.*} in its command` | [Plugin errors](#plugin-command-references-user-config) |
| `headersHelper for MCP server '<name>' references ${user_config.*}` | [Plugin errors](#plugin-command-references-user-config) |
| `Plugin archive integrity check failed` | [Plugin errors](#plugin-archive-integrity-check-failed) |
| `because it's from a known malware source`, for a skill, plugin, or folder | Follow the fix in the message. |
| `SHA pin verification failed: submodule` / `Could not confirm that this repository's submodules are on their recorded commits` | [Git submodules in the marketplace repository](/docs/en/plugins/marketplace-reference#git-submodules-in-the-marketplace-repository) |
| `Couldn't finish the checkout. Run with --debug.`, for a plugin or marketplace | Start a session with [`claude --debug-file <path>`](/docs/en/cli-reference#cli-flags) and repeat the install or update in `/plugin`. Read the debug log at that path for the cause. |
| `npm did not load the script that saves it`, for a plugin from npm | Use npm 7 or later on Node.js. If a script wraps npm, change the script to pass on the `NODE_OPTIONS` value that it receives. |
| `An npm plugin source must name a registry package` | [Plugin troubleshooting](/docs/en/plugins/troubleshooting#an-npm-plugin-source-must-name-a-registry-package) |
| `The packages it lists are not installed` / `The packages it lists were not installed, because` | [Plugin troubleshooting](/docs/en/plugins/troubleshooting#the-packages-it-lists-are-not-installed) |
| `does not load (...), so Claude Code ignores the whole file` | [Plugin troubleshooting](/docs/en/plugins/troubleshooting#does-not-load-so-claude-code-ignores-the-whole-file) |
| `<plugin> stays at <version>, because version <version> would lack packages` | [Plugin troubleshooting](/docs/en/plugins/troubleshooting#the-packages-it-lists-are-not-installed) |
| `path escapes plugin directory` | [Plugin errors](#path-escapes-plugin-directory) |
| `path not loaded: <path> — it leads into .mcpb-cache` | [Containment and existence](/docs/en/plugins/manifest-reference#containment-and-existence) |
| `path not read: <path> is absolute or has a ".." part` | [Plugin errors](#server-file-path-not-read) |
| `Plugin path not found: <path>` | Fix the plugin path you started the session with. For a plugin synced from claude.ai, restart Claude Code, then run `/reload-plugins`. |
| `commands path not found: <path>` | [Plugin troubleshooting](/docs/en/plugins/troubleshooting#commands-path-not-found) |
| `Plugin not loaded: its manifest <path> was not read` | [Plugin errors](#plugin-not-loaded-its-manifest-was-not-read) |
| `path couldn't be checked` / `path could not be checked` | [Plugin errors](#path-could-not-be-checked) |
| `Couldn't load hooks from <path>` / `Failed to load hooks from <path>` / `Hook load failed` | [Plugin troubleshooting](/docs/en/plugins/troubleshooting#failed-to-load-hooks-from-and-hooks-that-dont-fire) |
| `hooks.json declares PreToolUse/PermissionRequest` | Put the events under a `hooks` key, as in the [plugin hooks example](/docs/en/plugins/components#hooks). |
| `its marketplace entry path does not stay inside the marketplace directory` | [Plugin errors](#marketplace-entry-path-does-not-stay-inside-the-marketplace-directory) |
| `Plugin source path refused` | [Plugin errors](#marketplace-entry-path-does-not-stay-inside-the-marketplace-directory) |
| `Failed to load marketplace configuration` | [Plugin errors](#failed-to-load-marketplace-configuration) |
| `Marketplace configuration file is corrupted` | [Plugin errors](#failed-to-load-marketplace-configuration) |
| `Not enabled because its enabledPlugins entry is a version list` | [`enabledPlugins`](/docs/en/settings-reference#enabledplugins) |
| `--plugin-dir copy of "<name>" ignored: your organization requires its own copy` | To load your copy too, change the [`name` field](/docs/en/plugins/manifest-reference#name) in your copy's manifest. |
| `is already taken by a plugin your organization requires` | Follow the fix in the message. See [Name conflicts](/docs/en/plugins/loading#name-conflicts). |
| `Plugin "<name>@synced" is required by your organization and can't be disabled here` | [Plugin errors](#plugin-is-required-by-your-organization) |
| `"<plugin>" was not uninstalled: it is still switched on in <file>` | [Plugin errors](#plugin-was-not-uninstalled) |
| `"<plugin>" was not uninstalled: <file> is there and could not be read` | [Plugin errors](#plugin-was-not-uninstalled) |
| `Plugin "<plugin>" was not uninstalled: installed_plugins.json` | [Plugin troubleshooting](/docs/en/plugins/troubleshooting#installed-plugins-json-holds-a-record-this-version-cannot-read) |
| `was updated or removed, so this hook did not run` | [Plugin troubleshooting](/docs/en/plugins/troubleshooting#plugin-directory-does-not-exist) |
| `Plugin directory does not exist: <path>` | [Plugin troubleshooting](/docs/en/plugins/troubleshooting#plugin-directory-does-not-exist) |
| `Plugin "<name>" set this session's agent` / ``A plugin's `agent` setting is deprecated`` | [`agent` setting](/docs/en/settings-reference#agent) |
| `Language server "<name>" couldn't start` | [Plugin troubleshooting](/docs/en/plugins/troubleshooting#language-server-doesnt-start) |
| `LSP server '<name>' quit, and its plugin turns restarts off` | [`restartOnCrash` and `maxRestarts` fields](/docs/en/plugins/manifest-reference#lspservers) |
| `Skipping connection (recent failure cached; retries automatically in 15 min, or edit the plugin config to retry now)` | [Plugin errors](#skipping-connection-recent-failure-cached) |
| `Couldn't check this plugin's permissions` | [Review a plugin before you install](/docs/en/plugins/security#review-a-plugin-before-you-install) |
| `won't load as a plugin because your organization's managed settings set "strictPluginOnlyCustomization"` | [Skills-directory plugins blocked by managed settings](/docs/en/plugins/loading#skills-directory-plugins-blocked-by-managed-settings) |
| `is not added on this machine, so your organization's marketplace policy keeps its plugins off` | [Add a marketplace](/docs/en/plugins/install#add-a-marketplace) |
| `A mod's http.fetch hook stopped this request` | [Turn mods on or off](/docs/en/plugins/mods/overview#turn-mods-on-or-off) |
| `Subagent spawn denied by a plugin` / `Workflow agent spawn denied by a plugin` | [Turn mods on or off](/docs/en/plugins/mods/overview#turn-mods-on-or-off) |
| `hook was skipped. "<mod>" runs first and sent the event on past it.` | If you listed the quoted mod in [`prependPlugins`](/docs/en/settings-reference#prependplugins) in your user settings, change that mod. Otherwise, ask your administrator. |
| `<file>: changed while it was read` | If `claude plugin validate` printed this, rerun it. Otherwise, restart the session. |
| `installed mods are off for now` | [Check whether mods can load](/docs/en/plugins/mods/troubleshoot#check-whether-mods-can-load) |
| `the hooks worker was lost with <mod>'s <event> hook in flight` | Fix the named mod. For one cause, see [`it crashed the hooks worker`](/docs/en/plugins/mods/troubleshoot#it-crashed-the-hooks-worker). |
| `dispatches in a row for fills by <mods>` | Change the named mods so they fill the prompt box at most eight times in a row. |
| `changed a slash command's typed line` | [Change command arguments](/docs/en/plugins/mods/events#change-command-arguments) |
| `no prompt.submit in flight carries an attachment under that id` | Call `$.prompt.media` inside the `prompt.submit` hook whose `e.attachments` lists the `id` you pass. Look up `$.prompt.media` in [the types for your build](/docs/en/plugins/mods/create#get-the-types-for-your-build). |
| `Error: No such tool available: <tool name>` | [Tool errors](#no-such-tool-available) |
| `Claude couldn't run /<name>. It runs only when you type it at the prompt.` | [Control who invokes a skill](/docs/en/skills#control-who-invokes-a-skill) |
| `MCP server "<name>" connection closed before the tool call was answered` | [Tool errors](#connection-closed-before-the-tool-call-was-answered) |
| `No file was sent: the first time that Claude Code sends a file to a connector` | [Approve files sent to a connector](/docs/en/mcp#approve-files-sent-to-a-connector) |
| `No file was sent: an organization policy doesn't allow sending files to claude.ai connectors` / `Your organization's settings don't allow sending files to connectors` | [Send files to a connector](/docs/en/mcp#send-files-to-a-connector) |
| `MCP server "<name>" is disabled — re-enable it via /mcp to use its tools` | [Tool errors](#mcp-server-is-disabled) |
| `Anthropic retired the Documents server` | [Uninstall the Documents plugin](/docs/en/plugins/cli-reference#plugin-uninstall) or remove the Documents MCP server. |
| `MCP server "<name>" has stopped. Call one of its tools or reconnect it.` | [Stdio servers that exit or fail to start](/docs/en/mcp#stdio-servers-that-exit-or-fail-to-start) |
| `Computer use is disabled by your organization's policy` / `Couldn't verify your organization's policy for computer use` / `Computer use is off because Claude Code couldn’t read your organization’s app list` | If the message names a fix, follow it. For the Team and Enterprise requirements, see [Computer use](/docs/en/computer-use). |
| `MCP server "<name>" tool "<tool>" timed out after <N>s. The server asked the user a question, and no answer came before the time limit.` | [Tool errors](#mcp-tool-call-timed-out-with-the-servers-question-unanswered) |
| `closed (ECONNRESET) before tool "<tool>" answered` / `failed with a TLS error (EPROTO) before tool "<tool>" answered` | Before retrying, check whether the tool call ran. |
| `The tool "<tool>" could not complete because it requires the user to open a URL` | [Respond to MCP elicitation requests](/docs/en/mcp#respond-to-mcp-elicitation-requests) |
| `The server's response is not a valid MCP response, so it was not read` | Before retrying, check whether the request ran. Report the error to the MCP server's author. |
| `Permission prompt tool returned an invalid result` | [Tool errors](#permission-prompt-tool-returned-an-invalid-result) |
| `would be spawned with zero tools — refusing` | [Tool errors](#agent-would-be-spawned-with-zero-tools) |
| `Claude Code keeps its sign-in tokens here` | [Credential management](/docs/en/authentication#credential-management) |
| `File is covered by a Read deny rule in your permission settings` | [Tool errors](#file-is-covered-by-a-read-deny-rule) |
| `Not run · permission denied` / `<N> actions not run · permission denied` | [Manage permissions](/docs/en/permissions#manage-permissions) |
| `needs approval before the command can run`, in a `claude -p` run | [Auto-approve tools](/docs/en/headless#auto-approve-tools) |
| `a Stop hook or /goal kept Claude from finishing, and a tool call was denied`, in a `claude -p` run | See [Stop hook hits the block cap](/docs/en/hooks-guide#stop-hook-hits-the-block-cap) and [Auto-approve tools](/docs/en/headless#auto-approve-tools). |
| `needs approval. The path is outside the working directories for this session` | See [Working directories](/docs/en/permissions#working-directories). For a `claude -p` run, also see [Auto-approve tools](/docs/en/headless#auto-approve-tools). |
| `This app must approve shell commands that use`, in an Agent SDK app or a `claude -p` run | [Allow a whole tool or only matching calls](/docs/en/agent-sdk/permissions#allow-a-whole-tool-or-only-matching-calls) |
| `<path> is outside <dirs>; the permissions.blockWritesOutsideWorkingDirectories setting blocks writes outside the working directories` | [Tool errors](#setting-blocks-writes-outside-the-working-directories) |
| `<path>: Writes outside the working directories are blocked (permissions.blockWritesOutsideWorkingDirectories)` | [Tool errors](#setting-blocks-writes-outside-the-working-directories) |
| `Writes to Claude Code settings files are blocked while permissions.blockWritesOutsideWorkingDirectories is on` | [Tool errors](#writes-to-claude-code-settings-files-are-blocked) |
| `This edit changes the frontmatter of a protected file`, in auto mode | If the edit keeps failing, edit the [protected file's](/docs/en/permission-modes#protected-paths) frontmatter yourself. |
| `This call was refused: it, or a script it names, holds or reads the account's email address` | Ask Claude to retry without the address. This refusal isn't a security boundary |
| `cannot contain null bytes (\0)` | [Tool errors](#path-cannot-contain-null-bytes) |
| `Path contains null bytes` | [Tool errors](#path-cannot-contain-null-bytes) |
| `CLAUDE_ENV_FILE (<path>) contains null bytes` | [Persist environment variables](/docs/en/hooks#persist-environment-variables) |
| `Environment variable <name> contains null bytes` | Remove the null bytes from the variable's value, then restart Claude Code. |
| `command contains the invisible character U+FEFF (byte order mark) or U+180E (Mongolian vowel separator), and was not run` | [Tool errors](#command-contains-an-invisible-character) |
| `not run: a file here has the name of this option` | Rerun the command with the fix in the message, such as `./*` in place of `*`. |
| `curl in Git Bash can garble the non-ASCII characters` | Ask Claude to pipe the non-ASCII text into `curl` with `echo`. |
| `This command's variables and substitutions expand to more text than the permission check reads, so it was not run` | Ask Claude to use fewer or shorter variables and substitutions. |
| `a thread ID in this reply belongs to another repository's pull request` | Ask Claude to look up the review thread's ID again. |
| `it is too long to hand to PowerShell on Windows` / `on Windows, one this long runs only if it can be checked whole` | Ask Claude to put the long text in a file and run a short command. |
| `Claude Code did not run this command` | Read the reason after the colon, and follow any fix that it names. |
| `Windows PowerShell 5.1 ignores -Include and -Exclude in Get-ChildItem -LiteralPath` | Ask Claude to filter with `Where-Object` instead. |
| `read-only in PowerShell in any letter case` | Ask Claude to rename the variable. |
| `This call was not run. Claude Code could not confirm that the shell is back in the directory`, from v2.1.323 | [Tool errors](#command-approved-before-a-restart-was-not-run) |
| `Claude Code can't be sure it read this command the way the shell will` | [`Dangerous rm operation not ruled out`](/docs/en/permission-modes#dangerous-rm-operation-not-ruled-out) |
| `No suitable shell found` | [`CLAUDE_CODE_SHELL` environment variable](/docs/en/env-vars#variables) |
| `File is too large to read as an image (the limit is 128MB)` | [Tool errors](#file-is-too-large-to-read-as-an-image) |
| `Cannot read this as an image: <path> is a pipe or a device` | [Tool errors](#file-is-too-large-to-read-as-an-image) |
| `could not fully check your permission rules` | [Actions no mode auto-approves](/docs/en/permission-modes#actions-no-mode-auto-approves) |
| `subagent_type is required: the general-purpose agent is not available in this session` | [Tool errors](#subagent-type-is-required) |
| `Agent type '<name>' not found. <file> was not loaded` / `Missing required "name" field in frontmatter` / `Missing required "description" field in frontmatter`, about a subagent | [Subagent files Claude Code skips](/docs/en/sub-agents#subagent-files-claude-code-skips) |
| `saved conversation has changed`, about a subagent | Ask Claude to finish the task itself or to start a new subagent that isn't a [fork](/docs/en/sub-agents#fork-the-current-conversation). |
| `agent() opts.model must be a string`, from a workflow | [Edit a saved script](/docs/en/workflows#edit-a-saved-script) |
| `Blocked: standalone sleep <N>` / `Blocked: sleep <N> followed by:`, or the same with `Start-Sleep` | [Monitor tool](/docs/en/tools-reference#monitor-tool) |
| `has nothing to read, so it could wait forever`, about a `cat` command | Ask Claude to remove the command or give it input. |
| `Permission to use Monitor has been denied: it runs code as Bash does, and a rule denies Bash.` | [Bash rules that deny or prompt for WebSocket watches](/docs/en/tools-reference#bash-rules-that-deny-or-prompt-for-websocket-watches) |
| `Error: this write left the memory index at MEMORY.md at ..., over its ... read limit` | [Tool errors](#memory-index-is-over-its-read-limit) |
| `Auto-memory’s MEMORY.md is over` / `Auto-memory’s MEMORY.md won’t load in full` | [Auto memory](/docs/en/memory#how-it-works) |
| `Working directory "<dir>" no longer exists, so this command was not run` | [What persists between commands](/docs/en/tools-reference#what-persists-between-commands) |
| `the settings passed with --settings or the SDK's settings option configure the sandbox but failed validation` | [Sandbox settings](/docs/en/settings-reference#sandbox-settings) |
| `Sandbox is required but failed to initialize: <reason>` | [Troubleshoot Bash sandboxing](/docs/en/sandbox-troubleshooting#commands-refused-with-sandbox-is-required) |
| `too long for macOS, which limits their total size` / `one path in the sandbox's rules is longer than macOS accepts` | Follow the fix in the message, such as shortening a path list or removing unused git worktrees. |
| `Sandbox is required (sandbox.failIfUnavailable) and stopped being available in this session: <reason>` | [Troubleshoot Bash sandboxing](/docs/en/sandbox-troubleshooting#commands-refused-with-sandbox-is-required) |
| `its settings require a command sandbox, and none is available there`, in a cloud session | Set up the [sandbox prerequisites](/docs/en/sandbox-setup#set-up-linux-and-wsl2) on the Linux computer that the message names, then restart Claude Code there. |
| `does not let a cloud session write into a folder that Windows or PowerShell runs code from` | Make the change yourself on the computer that the message names. |
| `For AWS STS and IAM the sandbox signs only GetCallerIdentity` | See this message's row in [Troubleshoot Bash sandboxing](/docs/en/sandbox-troubleshooting#connection-blocked-by-network-allowlist). |
| `This command matches a sandbox exclusion but ran in the sandbox` | [`sandbox.excludedCommands`](/docs/en/settings-reference#sandbox-excludedcommands) |
| `Sandbox prompt closed` | Ask Claude to try the blocked action again. |
| `Script execution timed out after 30000ms without yielding`, from a workflow | Ask Claude to fix the part of the [script](/docs/en/workflows) that runs for 30 seconds without awaiting anything. |
| `could not apply the sandbox's protections to this session's worktree` | [Sandbox settings](/docs/en/settings-reference#sandbox-settings) |
| `Cannot create worktree "<name>": git could write outside this repository` | [Claude Code refuses to use a worktree](/docs/en/worktrees#claude-code-refuses-to-use-a-worktree) |
| `Cannot enter worktree` / `Cannot enter an existing worktree` | [EnterWorktree tool behavior](/docs/en/tools-reference#enterworktree-tool-behavior) |
| `The session was not moved: <path> leads to another folder through a symlink` | [Claude Code refuses to use a worktree](/docs/en/worktrees#claude-code-refuses-to-use-a-worktree) |
| `Refusing to use <path> as an isolation worktree` | [Claude Code refuses to use a worktree](/docs/en/worktrees#claude-code-refuses-to-use-a-worktree) |
| `No worktree was made or entered, because this session didn't start with the repository at <path>`, in a self-hosted environment | To work without a worktree, ask Claude to `cd` to the repository. To work in a worktree, ask Claude to run `git worktree add` and `cd` to the new worktree. |
| `pkill: refusing to run — this pattern matches the Claude CLI process` | [Tool errors](#pkill-pattern-matches-the-claude-code-process) |
| `is systemd --user`, from `kill` or `pkill` | Ask Claude to use the process ID of the process that you want to stop. |
| `Sandbox settings can't be changed here` / `Sandbox settings are overridden by a higher-priority configuration` | [Troubleshoot Bash sandboxing](/docs/en/sandbox-troubleshooting#sandbox-settings-overridden) |
| `Nothing excluded.`, from `/sandbox exclude` | [`sandbox.excludedCommands`](/docs/en/settings-reference#sandbox-excludedcommands) |
| `GH_HOST names a host other than github.com` / `GH_REPO names a host other than github.com` | Ask Claude to pass `--hostname <host>` on the `gh api` command, as in `gh api --hostname ghe.example.com repos/my-org/my-repo/pulls`. For `GH_REPO`, also have Claude replace the command's `{owner}` and `{repo}` with real names. |
| `Failed to write to <name>'s inbox — nothing was sent` | [Tool errors](#failed-to-write-to-a-teammate-inbox) |
| `Failed to write the plan approval request to the lead's inbox — plan not submitted` | [Tool errors](#failed-to-write-to-a-teammate-inbox) |
| `Not sent — there was no way to deliver this notification`, from a subagent | Ask Claude to send the notification from the main conversation. |
| `Its agent definition was not restored: the folder its definition file came from is not trusted` | [Tool errors](#teammate-agent-definition-not-restored) |
| `Only a teammate can approve a shutdown request` | [Tool errors](#only-a-teammate-can-approve-a-shutdown-request) |
| `cannot be handed to a teammate intact` | [Tool errors](#command-line-deny-rule-cannot-be-handed-to-a-teammate) |
| `Message too large for cross-session delivery` | [Tool errors](#message-too-large-for-cross-session-delivery) |
| `Not sent — no agent named` | [See which sessions Claude can reach](/docs/en/cross-session-messaging#see-which-sessions-claude-can-reach) |
| `Too many messages to this session just now` | [Tool errors](#too-many-messages-to-this-session-just-now) |
| `Held a message from <sender>` / `Dropped the held message from <sender> without delivering it` | [Control inbound messages](/docs/en/cross-session-messaging#control-inbound-messages), or [Non-interactive sessions](/docs/en/cross-session-messaging#non-interactive-sessions) for `claude -p` |
| `Refused a message from a session of another config directory` / `takes messages only from sessions that use its config directory` | [Non-interactive sessions](/docs/en/cross-session-messaging#non-interactive-sessions) |
| `Cross-session message was dropped at the recipient session's inbox` | [Tool errors](#cross-session-message-dropped-at-the-inbox) |
| `Not confirmed: <name> may still get it` / `Timed out partway: <name> probably didn't get it` | Check the receiving session for the message before you ask Claude to send it again. |
| `that session has not exited, but the connection to it was refused` | Ask Claude to try again later. |
| `this session signs in with an API key, an auth token, a profile or workload identity, so it can't send under your claude.ai login` | [Cross-session messaging availability](/docs/en/cross-session-messaging#availability) |
| `Cross-session messaging is not available in this session` | [Cross-session messaging availability](/docs/en/cross-session-messaging#availability) |
| `Refusing to send: reply target is a symlink` / `Refusing to send: cannot vet reply target` | [Tool errors](#refusing-to-send-a-cross-session-message) |
| `Refusing to read <path>: its symlink resolution changed after permission was checked (<reason>)` / `Refusing to search <path>: its symlink resolution changed after permission was checked` | [Tool errors](#refusing-after-a-symlink-changed) |
| `Refusing to write <path>: its parent-directory symlink resolution changed after permission was checked` / `Refusing to write <path>: it is a symbolic link. Write to the link's target path instead` | [Tool errors](#refusing-after-a-symlink-changed) |
| `Refusing to write through symlink: <path>` / `Refusing to write into symlinked directory: <path>` | [Tool errors](#refusing-after-a-symlink-changed) |
| `Refusing to write <path>: where it leads on disk could not be determined` / `Refusing to read <path>: where it leads on disk could not be determined` | [Tool errors](#refusing-after-a-symlink-changed) |
| `Cannot use '<path>': it is or leads to a device or process file` | Give Claude a path that doesn't lead into `/proc` or `/dev`. |
| `EBUSY: Windows couldn't save the file` | Close any program that has the file open, then ask Claude to edit the file again. |
| `Refusing to search <path>: a path one of its Read deny rules is written through changed while the search was being prepared` / `Refusing to search <path>: it could not be opened` | [Tool errors](#refusing-after-a-symlink-changed) |
| `not read: symlink to a likely secret`, after an `@` mention | If you want Claude to read the file that the symlink points to, add a [`Read` allow rule](/docs/en/permissions#read-and-edit) for that file, then mention the symlink again. |
| `not read: symlink is broken or leaves the project`, after an `@` mention | If the symlink is broken, repair it. Otherwise, ask Claude to read the file that it points to. |
| `not read: too large`, after an `@` mention | Ask Claude to read the file by its path. |
| `can't be verified and was not run` / `Claude can't use tools in its working folder` / `Claude couldn't use a tool in its working folder` | If it keeps happening, start a new session in the place the message suggests. |
| `its permission check expired before it ran (too many concurrent file operations)` / `ripgrep was found only by name on PATH` | [Tool errors](#refusing-after-a-symlink-changed) |
| `The search failed, so this is not a "no matches" result: matches may exist` | [Tool errors](#the-search-failed) |
| `task output swap refused (tasks dir moved or linked)` | [Tool errors](#task-output-swap-refused) |
| `Command killed: its output file was replaced or could no longer be verified` | [Tool errors](#task-output-swap-refused) |
| `Disk full: this computer's volume holding <dir> (Claude Code's temporary directory) has <n> MB free` / `Nearly out of inodes: this computer's volume holding <dir>` | [Tool errors](#disk-quota-or-temp-filesystem-is-full) |
| `Disk full: a test write beside this command's output file` / `Disk quota used up: a test write beside this command's output file` | [Tool errors](#disk-quota-or-temp-filesystem-is-full) |
| `The command was not started: this computer's disk is full (ENOSPC)` / `the user's disk quota is used up (EDQUOT)` | [Tool errors](#disk-quota-or-temp-filesystem-is-full) |
| `The sandbox could not create <dir>, a folder it must protect from the command, because the temp disk is full` | Free space on the temp disk or repair it, then have Claude run the command again. |
| `EIO: the drive did not confirm that it stored the new content` | Check that the drive has free space and is working, then make the change again. |
| `Your disk quota is full on the filesystem with Claude Code's temp directory <dir> (EDQUOT)` / `The filesystem with Claude Code's temp directory <dir>, or your disk quota on it, is full (ENOSPC)` | [Tool errors](#disk-quota-or-temp-filesystem-is-full) |
| `Command output was lost: the temp filesystem at <dir> is full` / `is out of inodes` | [Tool errors](#disk-quota-or-temp-filesystem-is-full) |
| `File is not valid UTF-8` | [Tool errors](#file-is-not-valid-utf-8) |
| `File has NUL bytes in its first 8 KB` / `File is UTF-16 big-endian (it starts FE FF), which these tools cannot write` | Ask Claude to make the change with a shell command that keeps the file's encoding. |
| `File starts with the UTF-16LE byte-order mark (FF FE) but has an odd number of bytes` | Ask Claude to fix the file's length with a shell command. |
| `The existing file is too large to overwrite (1GB limit)` / `File is too large to edit` | Ask Claude to change the file with a shell command. |
| `git is not installed on this Mac. To install it, run xcode-select --install, then try again.` | [Tool errors](#git-is-not-installed-on-this-mac) |
| `Refusing to apply edits to <path>: a hook is configured for file edits in this session` | [Tool errors](#a-hook-is-configured-for-file-edits) |
| `their editor did not confirm in time that it had saved their own changes to the file`, after you accept a diff in VS Code | Save the file in VS Code, then ask Claude to make the edit again. |
| `no longer leads where it did` / `Could not confirm that working directory "<cwd>" is the directory that this command was permission-checked in` | Ask Claude to try again. |
| `This call was interrupted before it returned a result` | If you still need the result, ask Claude to run the call again. |
| `deferred this call, but`, from a `PreToolUse` hook | [Defer a tool call for later](/docs/en/hooks#defer-a-tool-call-for-later) |
| `Hook [<name>] exited with code <N>` / `Hook [<name>] ended without an exit code` | [Hook error in output](/docs/en/hooks-guide#hook-error-in-output) |
| `so it didn't block this action` / `so it didn't check this action`, about a hook | [Hook error in output](/docs/en/hooks-guide#hook-error-in-output), [Block the action when a hook fails](/docs/en/hooks#block-the-action-when-a-hook-fails) |
| `The hook didn't finish within its timeout`, from an `asyncRewake` hook | [Timeouts](/docs/en/hooks#timeouts) |
| `blocking because onFailure is "block"` | [Block the action when a hook fails](/docs/en/hooks#block-the-action-when-a-hook-fails) |
| `a managed PostToolUse hook rewrote <tool> with a result that does not match its output shape` | [PostToolUse decision control](/docs/en/hooks#posttooluse-decision-control) |
| `Unsupported output format`, from a `PostToolUse` hook | [PostToolUse decision control](/docs/en/hooks#posttooluse-decision-control) |
| `in one call, so a Write could lose` | Ask Claude to read the whole file in one Read call, or to use Edit. |
| `holds characters that you can't see or type` | Tell Claude whether to keep those characters or remove them. |
| `the source file is not valid UTF-8 text` / `the source file is not valid UTF-16 text` | [Tool errors](#the-source-file-is-not-valid-utf-8-text) |
| `the source file has the replacement character U+FFFD` | [Tool errors](#the-source-file-is-not-valid-utf-8-text) |
| `Not published: that file is on a network share` | [Tool errors](#not-published-that-file-is-on-a-network-share) |
| `Not published: Claude sent the same content again after a newer version of the artifact turned it away` / `Not published: Claude sent its changes again over the same file after a newer version of the artifact turned them away` | [Tool errors](#not-published-a-newer-version-of-the-artifact-turned-it-away) |
| `A permission rule asks before every Read here`, when Claude publishes an artifact | [Manage permissions](/docs/en/permissions#manage-permissions) |
| `Reading a local file from outside this session's connected folders, or through a link, needs the approval card` | [Tool errors](#reading-a-local-file-from-outside-the-connected-folders) |
| `cannot read file_path (...) — the file could not be examined, and no one can answer the approval card` | [Tool errors](#reading-a-local-file-from-outside-the-connected-folders) |
| `WebFetch cannot fetch localhost or other hostnames without a dot` | [Tool errors](#webfetch-cannot-fetch-localhost) |
| `Claude Code is unable to fetch from ...` | [Tool errors](#claude-code-is-unable-to-fetch-from-a-host) |
| `No data for <n>s. The site or this network isn't answering.` | If the site is slow, set the [`CLAUDE_CODE_WEBFETCH_SILENCE_MS`](/docs/en/env-vars#variables) environment variable to a longer time in milliseconds. |
| `The safety check for domain ... is rate-limited` | [Tool errors](#webfetch-domain-safety-check-failed) |
| `The safety check for domain ... is temporarily rate-limited` | [Tool errors](#webfetch-domain-safety-check-failed) |
| `Unable to verify if domain ... is safe to fetch` | [Tool errors](#webfetch-domain-safety-check-failed) |
| `Connection timed out. The site or this network isn't answering.`, from WebFetch | [`CLAUDE_CODE_WEBFETCH_SILENCE_MS` environment variable](/docs/en/env-vars#variables) |
| `The site refused Claude's visit` / `The site's rules don't let Claude read this page` / `The site says this page doesn't exist` / `The site may be down, or Claude can't read this page's format` / `Too many requests right now` / `Something went wrong on our side, not on the site's`, from WebFetch | To see the full result that Claude received, press `Ctrl+O` in the terminal. |
| `The following domains are not accessible to our user agent`, from the API during a web search | Ask Claude to search again without the sites that the message lists. |
| `has closed, so this server no longer works` | [Migrate from standalone Claude Design to Claude](https://support.claude.com/en/articles/17440474-migrate-from-standalone-claude-design-to-claude) |
| `This design system moved to Claude` / `This design system is moving to Claude` | [Migrate from standalone Claude Design to Claude](https://support.claude.com/en/articles/17440474-migrate-from-standalone-claude-design-to-claude) |
| `MCP tool "<tool>" on server "<server>" needs a person's approval, which a hook's call can't ask for` | The [hook](/docs/en/hooks#mcp-tool-hook-fields) gave no verdict. Follow the fix in the message. |
| `MCP tool "<tool>" on server "<server>" gave no answer that could be read` / `answered without its text` | [How an MCP tool hook's result is read](/docs/en/hooks#how-the-tools-result-is-read) |
| `Hooks can't call`, followed by an MCP server or tool name | [MCP tool hook fields](/docs/en/hooks#mcp-tool-hook-fields) |
| `Can't open MCP settings while no terminal is attached to this background session` | [Background session errors](#commands-refused-in-a-background-session) |
| `Can't open MCP settings in a background session` | [Background session errors](#commands-refused-in-a-background-session) |
| `blocked because the path is spelled in a form that cannot be safely resolved` | [Background session errors](#write-or-command-blocked-because-the-path-cannot-be-safely-resolved) |
| `blocked because the path is network-shaped` | [Background session errors](#write-or-command-blocked-because-the-path-names-a-network-location) |
| `is isolated in the worktree <path>, but <reason>. Refusing to run` | [Background session errors](#command-blocked-by-the-worktree-isolation-checks) |
| `too complex to verify that it stays inside the worktree` | [Background session errors](#command-blocked-by-the-worktree-isolation-checks) |
| `This session has no saved transcript` | [Background session errors](#this-session-has-no-saved-transcript) |
| `Can't move to the background. This session isn't fully saved to disk` | Run `/export` to keep a copy of the conversation. Fix the [failing transcript writes](#transcript-writes-are-failing). Run `/compact` to save a summary of the conversation, then move the session to the background. |
| `Can't open — this session is running in another terminal` | [Background session errors](#this-session-is-running-in-another-terminal) |
| `running in tmux pane <pane>` / `running in VS Code` / `running in the Claude Desktop app` | [Background session errors](#this-session-is-running-in-another-terminal) |
| `running in a background agent`, after `/resume` in agent view | Use that [background session](/docs/en/agent-view#the-supervisor-process), or stop it and then try again. |
| `This conversation is already open in another running Claude session` | [Background session errors](#this-session-is-running-in-another-terminal) |
| `This session's saved conversation is no longer on disk` / `This session's file is no longer on disk ... ctrl+x to remove the row` | [Background session errors](#this-sessions-saved-conversation-is-no-longer-on-disk) |
| `This forked session could not be started. Fork the conversation again to retry.` | [Background session errors](#this-forked-session-could-not-be-started) |
| `Run claude --resume <id> — the background service lacks this terminal's key or token` | [Resume a session](/docs/en/sessions#resume-a-session) |
| `a background session started from here isn't --bare, so it can't use this session's API key` | [Bare mode](/docs/en/headless#start-faster-with-bare-mode) |
| `Bypass permissions was requested at launch and ignored` | [Bypass permissions ignored in a background session](/docs/en/permission-modes#bypass-permissions-ignored-in-a-background-session) |
| `--dangerously-load-development-channels was ignored` | [Test during the research preview](/docs/en/channels-reference#test-during-the-research-preview) |
| `kept <id> — its worktree is still at <path>` | [Background session errors](#worktree-has-commits-that-are-not-pushed-anywhere) if the message's next line mentions unpushed commits, otherwise [What deleting a session removes](/docs/en/agent-view#what-deleting-a-session-removes) |
| `kept <id> — <n> unpushed commits on <branch>` | [Background session errors](#worktree-has-commits-that-are-not-pushed-anywhere) |
| `kept <id> — worktree has commits that are not pushed anywhere` | [Background session errors](#worktree-has-commits-that-are-not-pushed-anywhere) |
| `Couldn't remove worktree` | [Clean up worktrees](/docs/en/worktrees#clean-up-worktrees) |
| `Worktree kept at` with `another Claude Code session (...) is running in it` | [Clean up worktrees](/docs/en/worktrees#clean-up-worktrees) |
| `Worktree kept: a <kind> is still running` / `Worktree kept: teammates that started there` / `Worktree kept: this session doesn't own it` | To leave the worktree now, ask Claude to exit it without removing it. |
| `is mounted in the worktree` / `has something mounted at` | Unmount the disk or folder that's mounted inside the worktree, then try again. |
| `terminal host process died — press Enter to restart` / `This session's terminal host process died` | [Background session errors](#terminal-host-process-died) |
| `Session isn't responding` / `Press enter again to restart this session — it isn't responding` | [Background session errors](#session-isnt-responding) |
| `Session <id> was stopped while the respawn was in flight` | [Background session errors](#session-was-stopped-while-the-respawn-was-in-flight) |
| `Can't /restart here. Exit and run claude respawn --all` | [Manage sessions from the shell](/docs/en/agent-view#manage-sessions-from-the-shell) |
| `This session was running agent '<name>', which is no longer available` | [Background session errors](#session-agent-no-longer-available) |
| `This session restarted <time> after its next /loop wakeup was due, so that wakeup will not fire` | [Background session errors](#restarted-after-its-next-loop-wakeup-was-due) |
| `No LLM gateway: a gateway set in your shell isn't passed to a session opened from another folder` | [Background session errors](#no-llm-gateway-opened-from-another-folder) |
| `No LLM gateway: opened from another folder · respawn from <folder>` | [Background session errors](#no-llm-gateway-opened-from-another-folder) |
| `the background service doesn't have this session's API key, token or workload identity` / `this background session can't use its API key, token or workload identity here` | [Manage sessions from the shell](/docs/en/agent-view#manage-sessions-from-the-shell) |
| `This session was started with <sign-in>, and this run would send its history using` | [`--allow-account-switch` flag](/docs/en/cli-reference#cli-flags) |
| `Nothing was sent: this session can't continue on your current sign-in` | [Log in to Claude Code](/docs/en/authentication#log-in-to-claude-code) |
| `Nothing was sent: this session's profile isn't here` / `crashed and not restarted, because a restart could change its profile` | [Anthropic profiles](/docs/en/authentication#anthropic-profiles-and-federation-credentials) |
| `this session was saved by an older version, which didn't keep its sign-in` / `the background service that is running is an older version, which can't keep this session's profile` | [Where state is stored](/docs/en/agent-view#where-state-is-stored) |
| `CLAUDE_CODE_OAUTH_TOKEN wouldn't reach a background session` | [Authentication precedence](/docs/en/authentication#authentication-precedence) |
| `CLAUDE_CODE_PROCESS_WRAPPER: launcher ...` | [Background session errors](#claude_code_process_wrapper-launcher-errors) |
| `EUNKNOWN: unknown error, uv_spawn` | [Background session errors](#eunknown-when-starting-a-background-session) |
| `EACCES: permission denied, posix_spawn` | [Background session errors](#eacces-when-starting-a-background-session) |
| `exited before it became reachable` | [Background session errors](#background-service-exited-before-it-became-reachable) |
| `background service did not respond` | [Agent view says the background service did not respond](/docs/en/agent-view#agent-view-says-the-background-service-did-not-respond) |
| `Claude Code is updating — run your command again to use the new version` | [Manage sessions from the shell](/docs/en/agent-view#manage-sessions-from-the-shell) |
| `Couldn't start a background session (working directory no longer exists or is not accessible: ...)` | [Background session errors](#working-directory-no-longer-exists-when-starting-a-background-session) |
| `Workspace not trusted.` when starting or restarting a background session | [Background session errors](#workspace-not-trusted-when-dispatching-a-background-session) |
| `Added folder not trusted: <path>` | [Workspace trust](/docs/en/permissions#project-allow-rules-and-workspace-trust) |
| `Claude Code is being updated by npm on this machine (still not runnable after 2 min, ...)` | [Background session errors](#eacces-when-starting-a-background-session) |
| ``Couldn't start the session. Run `claude daemon stop --any` `` | [Manage sessions from the shell](/docs/en/agent-view#manage-sessions-from-the-shell) |
| `daemon binary was deleted (upgrade in progress)` | [Manage sessions from the shell](/docs/en/agent-view#manage-sessions-from-the-shell) |
| `Claude Code process exited with code N` | [Wrapper and IDE errors](#claude-code-process-exited-with-code-n) |
| `This session’s branch or tag couldn’t be found`, in a self-hosted environment | [Self-hosted environment troubleshooting](/docs/en/self-hosted-environments-deploy#no-longer-exists-on-the-remote) |
| `The runner doesn't allow a setting in` / `The runner can't read`, in a self-hosted environment | See the [`--confine-repo-settings` flag](/docs/en/self-hosted-environments-reference#runner-cli-flags) and [Repository-committed permission rules](/docs/en/self-hosted-environments-configuration#repository-committed-permission-rules). |
| `This session belongs to a different organization than required`, in a self-hosted environment | [`forceLoginOrgUUID`](/docs/en/settings-reference#forceloginorguuid) |
| `This session’s repository couldn’t be prepared` / `Claude Code couldn’t start in this self-hosted environment` | [Self-hosted environment troubleshooting](/docs/en/self-hosted-environments-deploy#troubleshooting) |
| `This runner couldn’t reach bitbucket.org over SSH` / `could not reach bitbucket.org over SSH`, in a self-hosted environment | Follow the SSH config steps in the runner's log, or ask the team that manages the runner to follow them. |
| `This folder is not trusted, so`, in a self-hosted runner's log | [`--trust-workspace` flag](/docs/en/self-hosted-environments-reference#runner-cli-flags), [MCP servers](/docs/en/self-hosted-environments-configuration#mcp-servers) |
| `Not using the self-hosted runner's model access` | [`allowNestedModelAccessUnderForceLogin` setting](/docs/en/settings-reference#allownestedmodelaccessunderforcelogin), [`--nested-model-access` flag](/docs/en/self-hosted-environments-reference#runner-cli-flags) |
| `Subprocess initialization did not complete within 60000ms` | [Wrapper and IDE errors](#subprocess-initialization-did-not-complete-within-60000ms) |
| `Claude Code didn’t finish starting in time` / `Claude Code did not finish starting` | [Wrapper and IDE errors](#subprocess-initialization-did-not-complete-within-60000ms) |
| `The connection to Claude Code ended. Your message may not have been processed` / `The connection to Claude Code ended before this message completed` | [Wrapper and IDE errors](#the-connection-to-claude-code-ended-before-this-message-completed) |
| `Dictation error: The speech service refused the connection` / `Dictation error: The connection to the speech service was lost` / `Dictation error: Couldn’t connect to the speech service`, in VS Code | Run **Claude Code: Show Logs** from the Command Palette and search for `Speech-to-text`. |
| `The last request was refused`, on the VS Code sign-in screen | Select **Cancel**, then look up the conversation's error in this table. |
| `Plan not copied: The new session starts without a plan file.`, in VS Code | If you need the plan, ask Claude to write it again in the new session. |
| `Cloud sessions are unavailable while CLAUDE_CODE_DISABLE_NONESSENTIAL_TRAFFIC is set`, in VS Code | Open your cloud sessions at [claude.ai/code](https://claude.ai/code). |
| `Voice dictation is turned off by your organization`, in VS Code | Ask your administrator whether voice dictation is available for your organization. |
| `A message is still queued` / `A /clear is still queued`, when you rewind code in VS Code | Stop Claude, then follow the rest of the message. |
| `Diffs didn’t load` / `Couldn’t load the diff view or code colors`, in VS Code | Click a diff to try again, or reload the window. |
| `Settings file is empty, and another program may still be writing it: <path>`, in VS Code | Try again in a minute. If the message repeats, put `{}` in the file. |
| `Session was interrupted`, in an SSH session in the Desktop app | [Error cards in a session](/docs/en/desktop-ssh-troubleshooting#ssh-session-stops-or-fails-to-start) |
| `Claude Code on <host> stopped when its sign-in ended` / `Claude Code on <host> stopped when its sign-in expired`, in an SSH session in the Desktop app | [Task stopped while you were away](/docs/en/desktop-ssh-troubleshooting#limits-while-desktop-is-disconnected) |
| `<host> doesn’t have this conversation` / `<host> doesn’t have this conversation right now`, in an SSH session in the Desktop app | [Error cards in a session](/docs/en/desktop-ssh-troubleshooting#ssh-session-stops-or-fails-to-start) |
| `Claude no longer has the earlier messages`, in an SSH session in the Desktop app | Select **Start fresh**, or send your next message, which starts fresh. |
| `Couldn’t remove <folder>, so Claude still has access to it`, in the Desktop app | If the message doesn't give a step, see [Add or remove folders in a session](/docs/en/desktop#add-folders-to-a-session). |
| `Couldn’t create a worktree on <host>`, in an SSH session in the Desktop app | Check the card's details for the cause, then select **Try again** or send a message. |
| `Couldn’t start Claude Code on the remote host` / `Claude Code is missing on the remote host`, in an SSH session in the Desktop app | Select **Try again**, or send your message again, to reinstall Claude Code on the remote machine. |
| `Could not locate the Claude CLI on PATH` | [Wrapper and IDE errors](#could-not-locate-the-claude-cli-on-path) |
| `Claude Code could not be started from <command>: it is the <system> build, and this computer needs the <build> build` | If you set [`claudeCode.claudeProcessWrapper`](/docs/en/vs-code-settings#extension-settings), point it at a program built for `<build>`. Otherwise, install the VS Code extension package for `<build>`. |
| `The Claude Code program for this computer, the <build> build, could not be found` / `Claude Code couldn’t start. The program for this computer, the <build> build, couldn’t be found` | [Wrapper and IDE errors](#the-claude-code-program-for-this-computer-could-not-be-found) |
| `Claude Code could not be started from <command> (permission denied)` | [Wrapper and IDE errors](#wrapper-and-ide-errors) |
| `Couldn't save your change to session groups` | [Organize sessions into groups](/docs/en/vs-code#organize-sessions-into-groups) |
| `Restored the code, but skipped N files` | [Rewind warnings and errors](#restored-the-code-but-skipped-files) |
| `No files were restored: N files failed (backup missing, or the file could not be updated)` | [Rewind warnings and errors](#no-files-were-restored) |
| `Couldn't restore N files: the backup is missing or the file can't be written` | Make the files that failed writable, then restore them from version control. |
| `Kept N files created since then, because a restore failed` | If you don't want the files Claude created after the checkpoint, delete them. |
| `The file backups are still being copied. Nothing was changed. Try again in a moment.` | Select the same point in [`/rewind`](/docs/en/checkpointing) again. When you restore code soon after [`/branch`](/docs/en/sessions#branch-a-session), Claude Code can still be copying the file backups to the new session. |
| `Transcript writes are failing (...)` | [Session saving warnings](#transcript-writes-are-failing) |
| `Transcript saving is off — CLAUDE_CODE_SKIP_PROMPT_HISTORY is set` | [Session saving warnings](#transcript-saving-is-off-skip-prompt-history) |
| `isn't being saved`, from a command such as `/branch` or `/fork` | To keep a copy of the conversation, run [`/export`](/docs/en/commands#all-commands). See [Session saving warnings](#session-saving-warnings). |
| `Can't save this conversation` / `Can't save conversation to <folder>` | To keep a copy of the conversation, run [`/export`](/docs/en/commands#all-commands) before you exit. If a file or broken symlink blocks the folder path that the message shows, move the file or repair the symlink. |
| `This conversation is still filed under the worktree or folder that it left` | To resume the conversation, run the command printed with the message. |
| `Transcript saving is off — inherited CLAUDE_CODE_CHILD_SESSION marker` | [Session saving warnings](#transcript-saving-is-off-child-session-marker) |
| `Claude Code's fullscreen renderer didn't finish starting last time on this machine` / `Claude Code's fullscreen renderer has repeatedly failed to start on this machine` | [Fullscreen rendering](/docs/en/fullscreen#fullscreen-renderer-didnt-finish-starting) |
| `Claude Code exited after an unrecoverable interface error (...)` | [Configuration warnings](#exited-after-an-unrecoverable-interface-error) |
| `Agent descriptions are over the 15.0k-token limit` | [Configuration warnings](#agent-descriptions-are-over-the-15000-token-limit) |
| `agent descriptions are too long` | [Configuration warnings](#agent-descriptions-are-over-the-15000-token-limit) |
| `declares type "claudeai-proxy", which only claude.ai connectors use` | Remove the entry from your MCP config. See [Use MCP servers from claude.ai](/docs/en/mcp#use-mcp-servers-from-claude-ai). |
| `Debug log not written to <path>` | Follow the fix in the message, such as restarting with a different `--debug-file` path. |
| `hook needs quotes around a path with a space` | [Configuration warnings](#hook-needs-quotes-around-a-path-with-a-space) |
| `Instruction file not loaded` | [Configuration warnings](#instruction-file-not-loaded) |
| `can’t be read properly until it’s saved as UTF-8` | Save the file as UTF-8. |
| `~/.claude/CLAUDE.md and ~/.claude/rules no longer load here because CLAUDE_CONFIG_DIR is set` / `~/.claude/CLAUDE.md no longer loads` | Add `@~/.claude/CLAUDE.md` to the `CLAUDE.md` file in your [`CLAUDE_CONFIG_DIR`](/docs/en/env-vars#variables) directory, and make that directory's `rules` folder a symlink to `~/.claude/rules` to keep your rules. |
| `loads for every file · frontmatter`, in `/status` | [Rule frontmatter reference](/docs/en/memory#rules-frontmatter-reference) |
| `may not load · "paths" has` / `may load for files it should exclude`, in `/status` | [Path-specific rules](/docs/en/memory#path-specific-rules) |
| `CLAUDE_CONFIG_DIR needs a full path` | [Set variables in settings files](/docs/en/env-vars#in-settings-files) |
| `Not loaded: rename <path>, then restart — its name uses "<name>", a name reserved for the skills synced from your claude.ai account` | [Configuration warnings](#a-skill-command-or-workflow-wasnt-loaded-because-its-name-is-reserved) |
| `N skill or command names refused: run with --debug to see which ([names]), rename, then restart` | [Configuration warnings](#skill-or-command-name-refused) |
| `Frontmatter not read`, in the `/` menu or `/help` | [Skill not triggering](/docs/en/skills#skill-not-triggering) |
| `Ignoring N permissions.allow entries from ... this workspace has not been trusted` | [Configuration warnings](#workspace-has-not-been-trusted) |
| `Skills, commands and agents from ... were not loaded: that repository isn't trusted yet` | [How workspace trust works](/docs/en/permissions#how-workspace-trust-works) |
| `set your own sign-in in your shell or ~/.claude/settings.json` | [Variables Claude Code ignores in `env`](/docs/en/settings-reference#variables-claude-code-ignores-in-env) |
| `Two Claude Code config files exist: this run uses <path>, not <path>` | [Configuration warnings](#two-claude-code-config-files-exist) |
| `a settings change wasn't saved` / `couldn't turn on <plugin>` | Make `~/.claude/settings.json` and the project's `.claude/settings.local.json` writable, then make the change again. If another tool generates the file, see [A change is lost in new sessions](/docs/en/settings#a-change-you-made-in-claude-code-is-lost-in-new-sessions). If a file isn't valid, see [Fix a broken settings file](/docs/en/settings#fix-a-broken-settings-file). |
| `Turned off <rule> for now, but couldn't delete it from the settings file` | Remove the rule from the [settings file](/docs/en/settings#edit-a-settings-file) that lists it. |
| `Make this change again later: <path> could not be updated, so it applies to this session only` | [Configuration warnings](#make-this-change-again-later) |
| `Claude Code couldn't read <path>, which another account owns` | Use `sudo` to read the file at the path after `It moved the file to`. Copy what you need before the [retention sweep](/docs/en/claude-directory#cleaned-up-automatically) deletes the file. |
| `Couldn't save this change to <file>` | [A change you made in Claude Code is lost in new sessions](/docs/en/settings#a-change-you-made-in-claude-code-is-lost-in-new-sessions) |
| `has an error and didn't load` / `has an error. Until it's fixed` / `has an error. Only its` | [Fix a broken settings file](/docs/en/settings#fix-a-broken-settings-file) |
| `The file turns the sandbox on` / `turns the sandbox on but has a mistake` / `A mistake in a settings file blocks this` | [Fix a broken settings file](/docs/en/settings#fix-a-broken-settings-file) |
| `is a network path, which cannot be added as a working directory` | [Configuration warnings](#working-directory-is-a-network-path) |
| `Remote managed settings failed to load (<cause>)` | [Configuration warnings](#remote-managed-settings-failed-to-load) |
| `Your organization requires remote managed settings to load, but they could not be loaded` | [Enforce fail-closed startup](/docs/en/server-managed-settings#enforce-fail-closed-startup) |
| `Remote managed settings are still loading` | [Configuration warnings](#remote-managed-settings-failed-to-load) |
| `Remote managed settings did not load` | [Configuration warnings](#remote-managed-settings-failed-to-load) |
| `Switched to Manual because your organization's settings didn't load` | [Configuration warnings](#remote-managed-settings-failed-to-load) |
| `Claude Code couldn't load your organization's settings` / `Claude Code couldn't reach Anthropic to load your organization's settings` / `requires them before a session can start` | [Configuration warnings](#couldnt-load-your-organizations-settings) |
| `Claude Code does not use ALL_PROXY to load your organization's settings` | [Fetch and caching behavior](/docs/en/server-managed-settings#fetch-and-caching-behavior) |
| `Claude Code can't start this session yet` | [Configuration warnings](#couldnt-load-your-organizations-settings) |
| `Your Claude session has expired. Sign in again to continue (claude auth login).` | [Configuration warnings](#couldnt-load-your-organizations-settings) |
| `Couldn't load settings from Cloud gateway <url>` | [Enforce fail-closed startup](/docs/en/server-managed-settings#enforce-fail-closed-startup) |
| `Managed settings were not approved; exiting without applying them.` | [Configuration warnings](#managed-settings-were-not-approved) |
| `Your organization's managed settings need your approval, which couldn't be asked for here.` | [Configuration warnings](#managed-settings-need-your-approval) |
| `Your organization may apply global configuration to Claude Code` | [Security approval dialogs](/docs/en/server-managed-settings#security-approval-dialogs) |
| `Errors detected in schema. Settings may not work as expected.`, in the managed settings editor on claude.ai | [Managed settings editor shows an error for a valid setting](/docs/en/server-managed-settings#editor-error-for-a-valid-setting) |
| `Claude Code can't start: your organization's managed settings block the default model` / `Claude Code can't start: your organization allows only the models listed in "availableModels"` | [Configuration warnings](#managed-settings-block-the-default-model) |
| `Your organization's managed settings allow Claude Code to use: <providers>` | [Configuration warnings](#managed-settings-dont-allow-this-api-provider) |
| `Your organization's managed settings allow Claude Code to use no API provider at all` | [Configuration warnings](#managed-settings-dont-allow-this-api-provider) |
| `Your organization's managed settings (allowedProviders) leave no sign-in you can use here` | [`allowedProviders`](/docs/en/settings-reference#allowedproviders) |
| `MCP server <name> is blocked by enterprise managed policy` | [Configuration warnings](#mcp-server-is-blocked-by-enterprise-managed-policy) |
| `blocked by an unexpected stop earlier in this session (reconnect via /mcp)` | [Stdio servers that exit or fail to start](/docs/en/mcp#stdio-servers-that-exit-or-fail-to-start) |
| `"<name>" is a reserved MCP server name and was not loaded` | [Configuration warnings](#mcp-server-name-is-reserved) |
| `Managed MCP server "<name>" was ignored` / `Managed MCP server was ignored` | [What a managed server entry can contain](/docs/en/managed-mcp#what-an-entry-can-contain) |
| `To allow a claude.ai connector, enter its address as serverUrl` | [How `serverName` entries match](/docs/en/managed-mcp#how-servername-entries-match) |
| `Your organization's MCP servers are missing` | [When provided servers connect](/docs/en/managed-mcp#when-provided-servers-connect) |
| `Managed settings document could not be parsed as a JSON object; none of its settings are in effect. Fix or remove it.` | [Configuration warnings](#managed-settings-document-could-not-be-parsed) |
| `Your organization's policy could not be read, so this session cannot run a turn.` | Send the error to your administrator. |
| `policyHelper failed` | [Helper failures](/docs/en/settings-reference#helper-failures) |
| `Managed settings drop-in directory could not be read` | [Configuration warnings](#managed-settings-document-could-not-be-parsed) |
| `Unable to read managed policy settings` | [Configuration warnings](#unable-to-read-managed-policy-settings) |
| `Managed settings contain invalid entries, including PreToolUse/PermissionRequest hooks that are NOT loaded; fix or remove each entry:` | [Configuration warnings](#managed-settings-hooks-not-loaded) |
| `Not a Boolean, but it can still turn off hooks and block command-sourced plugins` / `sent a non-Boolean disableAllHooks` | Ask the developer of the app that started Claude Code to send `disableAllHooks` as `true` or `false`, without quotes. |
| `These settings files have errors` / `did not load, so nothing in them is in effect` / `These settings entries were skipped` in a `-p` run | [Broken settings in a `-p` run](/docs/en/settings#broken-settings-in-a-p-run) |
| `Your organization's <event> hook (<name>) failed, so the session continued without it` | [Block the action when a hook fails](/docs/en/hooks#block-the-action-when-a-hook-fails) |
| `It went directly, not through your proxy`, from an HTTP hook | Check that the hook's server is running on your machine, or follow the fix in the message. |
| `otelHeadersHelper failed; telemetry is not being exported. See /status: ...` | [Configuration warnings](#otelheadershelper-failed) |
| `apply_flag_settings: nothing in this request was applied and earlier settings stay in force. Fix or remove these invalid settings and send it again` | [`applyFlagSettings()`](/docs/en/agent-sdk/typescript#applyflagsettings) |
| `Invalid JSON provided to --settings` / `Invalid JSON provided to the settings option` | [`--settings` flag](/docs/en/cli-reference#cli-flags) or [`settings` option](/docs/en/agent-sdk/typescript#options) |
| `"crossSessionInbound" must be one of "accept", "hold", "refuse"` | [Configuration warnings](#crosssessioninbound-must-be-one-of-accept-hold-refuse) |
| `"teammateMode" must be one of "auto", "tmux", "iterm2", "in-process"` | [`teammateMode`](/docs/en/settings-reference#teammatemode) |
| `The approved plan was saved to <path>, which this session uses from now on` / `The approved plan could not be saved to <path>` | [`plansDirectory`](/docs/en/settings-reference#plansdirectory) |
| `API Error: ANTHROPIC_FOUNDRY_RESOURCE must be a Foundry resource name` | [Configuration warnings](#anthropic-foundry-resource-must-be-a-foundry-resource-name) |
| `... isn't a valid region name · using ... instead` | Region variables for [Amazon Bedrock](/docs/en/amazon-bedrock#3-configure-claude-code) or [Google Cloud's Agent Platform](/docs/en/google-vertex-ai#4-configure-claude-code) |
| `AWS region ... can't run ...` | [Pin model versions on Amazon Bedrock](/docs/en/amazon-bedrock#4-pin-model-versions) |
| `AWS region ... can't use ANTHROPIC_BEDROCK_REGION_PREFIX=...` | [Cross-region inference profile prefixes](/docs/en/amazon-bedrock#cross-region-inference-profile-prefixes) |
| `No Vertex region is set for ...` | Region variables for [Google Cloud's Agent Platform](/docs/en/google-vertex-ai#4-configure-claude-code) |
| `Resumed with <model> instead of <model>` | [Which model a resumed session uses](/docs/en/model-config#which-model-a-resumed-session-uses) |
| `headersHelper not run — this workspace has no persisted trust` | [Configuration warnings](#headershelper-not-run) |
| `Invalid permission rule "..." was skipped: Malformed Tool(content) rule` | [Configuration warnings](#malformed-tool-content-rule) |
| `doesn't look like a complete rule` | [Permission rule syntax](/docs/en/permissions#permission-rule-syntax) |
| `matches no tool · check for typos` / `matches no known tool — check for typos` | [Configuration warnings](#matches-no-tool) |
| `hook matcher <matcher> matches no tool`, in `/status` | [Matcher patterns](/docs/en/hooks#matcher-patterns) |
| `Parentheses in an MCP rule work only in deny and ask rules on one tool` | [Match a parameter on an MCP tool](/docs/en/permissions#match-a-parameter-on-an-mcp-tool) |
| `lets <tool> run without asking only in the working directories` / `adds nothing to <tool>'s default` | [Allow a file tool outside the working directories](/docs/en/permissions#allow-a-file-tool-outside-the-working-directories) |
| `... is not matched by file permission checks` | [Configuration warnings](#is-not-matched-by-file-permission-checks) |
| `Write(<path>) never matches · use Edit(<path>)` / `Glob(<path>) never matches · use Read(<path>)` | [Configuration warnings](#is-not-matched-by-file-permission-checks) |
| `... has a * in a variable's value` / `allows any command at the * in its value · use an exact value` | [Wildcard patterns](/docs/en/permissions#wildcard-patterns) |
| `... has a wildcard before the rest of the command` | [Configuration warnings](#has-a-wildcard-before-the-rest-of-the-command) |
| `allows any option at its * · use an exact value` | [Configuration warnings](#has-a-wildcard-before-the-rest-of-the-command) |
| `Denying Bash also turns off the PowerShell tool, so Claude has neither` | [Configuration warnings](#denying-bash-also-turns-off-the-powershell-tool) |
| `defaultMode ignored · CLAUDE_CODE_SUBPROCESS_ENV_SCRUB set` / `permissions.defaultMode doesn't apply while CLAUDE_CODE_SUBPROCESS_ENV_SCRUB is set` | [Manage permissions](/docs/en/permissions#manage-permissions) |
| `CLAUDE_CODE_DISABLE_1M_CONTEXT is set, but the 200K limit isn't enforced` | [Configuration warnings](#the-200k-limit-isnt-enforced) |
| `[1m] is in ... but not in ... · context is 200k tokens where it's missing` | The `[1m]` suffix in [Pin models for third-party deployments](/docs/en/model-config#pin-models-for-third-party-deployments) |
| `CLAUDE_CODE_AUTO_COMPACT_WINDOW="<value>" reads as <N> tokens, so Claude Code treats it as the 100k minimum` | [Values and warnings for `CLAUDE_CODE_AUTO_COMPACT_WINDOW`](/docs/en/model-config#claude_code_auto_compact_window-values) |
| `CLAUDE_CODE_AUTO_COMPACT_WINDOW="<value>" isn't a usable size, so Claude Code ignores it` | [Values and warnings for `CLAUDE_CODE_AUTO_COMPACT_WINDOW`](/docs/en/model-config#claude_code_auto_compact_window-values) |
| `Model "<model>" isn't recognized · context assumed to be <N> tokens` / `Claude Code doesn't recognize the model "<model>", so it assumes a context window of <N> tokens` | [Correct the window for a gateway or custom model ID](/docs/en/model-config#correct-the-window-for-a-gateway-or-custom-model-id) |
| `Model "<model>" isn't recognized · did you mean "<suggestion>"?` / `Claude Code doesn't recognize the model "<model>". Did you mean "<suggestion>"?` | [Fix a mistyped model name](/docs/en/model-config#fix-a-mistyped-model-name) |
| `this model isn't recognized` / `CLAUDE_CODE_AUTO_COMPACT_WINDOW isn't used as set` / `some files didn't load as commands` | [Configuration warnings](#configuration-warnings) |
| `[claude-code:unrecognized_model]` | [Configuration warnings](#unrecognized-model-id-on-a-request) |
| `is ignored — managed settings set allowManagedReadPathsOnly` / `is ignored — managed settings set allowManagedDomainsOnly` | [Configuration warnings](#sandbox-allow-entries-are-ignored-under-a-managed-lock) |
| `sandbox deny path on another computer is not enforced` / `Sandbox deny paths on another computer are not enforced` | Run `claude doctor` from your project folder to list those paths and see how to block them |
| `Sandbox mask files left behind at write-deny paths` | [Configuration warnings](#stale-sandbox-mask-files-left-by-a-killed-session) |
| `Stale sandbox mask files left by a killed session` | [Configuration warnings](#stale-sandbox-mask-files-left-by-a-killed-session) |
| `is the older name of "com.apple.trustd.agent"`, in `/status` on macOS | [`sandbox.enableWeakerNetworkIsolation`](/docs/en/settings-reference#sandbox-enableweakernetworkisolation) |
| `Ubuntu's AppArmor restriction on user namespaces stops bubblewrap here` | [Troubleshoot Bash sandboxing](/docs/en/sandbox-troubleshooting#apparmor-restriction-stops-bubblewrap) |
| `bwrap: setting up uid map: Permission denied` / `bwrap: loopback: Failed RTM_NEWADDR: Operation not permitted` | [Troubleshoot Bash sandboxing](/docs/en/sandbox-troubleshooting#bwrap-uid-map-permission-denied) |
| `apply-seccomp: write /proc/self/setgroups` on Ubuntu | [Troubleshoot Bash sandboxing](/docs/en/sandbox-troubleshooting#add-an-apparmor-profile-for-bubblewrap) |
| Responses seem lower quality than usual | [Response quality](#responses-seem-lower-quality-than-usual) |

## Automatic retries

Claude Code retries transient failures up to 10 times with exponential backoff before showing you an error. It doesn't always retry a failure that arrives partway through Claude's response. When you see one of the errors on this page, Claude Code has already made whatever retries apply to that failure.

Claude Code retries these failures:

* Server errors, overloaded responses, and request timeouts that arrive before any of Claude's response has streamed.
* A server error or overloaded response that arrives after Claude has finished thinking but before it has started any text or tool call. Claude Code retries a server error at that point up to two times. Before v2.1.284, Claude Code ended the turn with the error at that point.
* Dropped connections. When a connection drops partway through a request before Claude has completed any part of its response, including its thinking, Claude Code re-issues the request with the same backoff and the turn continues, even if some text had already started streaming. When it drops after Claude has finished thinking but before it has started any text or tool call, Claude Code instead re-issues the request up to two times in quick succession, and ends the turn with `Connection lost before a response was produced` if the connection keeps dropping at that point.
* A connection broken by your computer going to sleep, at the same points as a dropped connection. Once the retry label names the specific reason, it reads `Connection lost while your computer was asleep`. If the turn ends after Claude has finished thinking but before any text or tool call, the message reads `Your computer went to sleep before a response was produced`.
* A stalled response stream, when the response headers have arrived but none of Claude's response has arrived, or when Claude has finished thinking but hasn't started any text or tool call: Claude Code aborts the stalled connection and streams the request again at most once. If the response stalls a second time after Claude has finished thinking but before any text or tool call, Claude Code ends the turn with `The response stalled before a response was produced`.
* A streaming request the API never answers with response headers, on a connection where the [first-byte deadline runs](/docs/en/network-config#streaming-idle-watchdogs). At the deadline, Claude Code aborts the request and re-sends it within the retry budget. If the deadline fires for a re-send too, the turn ends with [No response from API](#no-response-from-api). When you set `CLAUDE_CODE_RETRY_WATCHDOG`, Claude Code keeps re-sending within the budget instead.
* A streaming response that the API's output content filter stops before Claude has either finished thinking or started any text or tool call. Claude Code re-sends the request once, within the retry budget, and shows [Output blocked by content filtering policy](#output-blocked-by-content-filtering-policy) if the filter stops the second response too.
* Temporary 429 throttles, but not a gateway's spend-limit `429`, which isn't a throttle; see [Spend limit reached](#spend-limit-reached).
  * When you're signed in with a claude.ai subscription, this includes 429 throttles that don't carry your plan's quota headers. Before v2.1.199, Claude Code retried those throttles only for API key and Enterprise sign-ins.
* A request rejected because the input plus `max_tokens` exceeds the context limit. Re-sending it unchanged would fail the same way, so Claude Code retries with a reduced `max_tokens`, and stops retrying and compacts instead in two cases:
  * When no reduction can fit, for example when the conversation itself nearly fills the context window.
  * When a retry can't shrink `max_tokens` any further. Before v2.1.218, Claude Code could re-send a reduced request that still didn't fit, such as when the extended thinking budget exceeded the remaining context, until the retry budget ran out.
* A response that says Claude is calling a tool but contains no tool call. Claude Code retries by asking Claude for the tool call, up to two times. If both retries fail the same way, you see `The model's tool call could not be parsed (retry also failed).` and the turn ends. To try again, send another message. Before v2.1.307, Claude Code retried once before ending the turn.
* An expired or missing Google Cloud credential on [Google Cloud's Agent Platform](/docs/en/google-vertex-ai), or AWS credentials that fail to load on your machine. Claude Code discards its cached credentials and retries up to two times, then reports the error so you can re-authenticate right away, as described under [Could not load AWS or Google Cloud credentials](#could-not-load-aws-or-google-cloud-credentials). Before v2.1.228, Claude Code retried a failing Google Cloud credential through the full retry budget before showing the error.
* A `401` or `403` from the Anthropic API, directly or through an [LLM gateway](/docs/en/llm-gateway), while an [`apiKeyHelper`](/docs/en/settings-reference#apikeyhelper) script supplies the credential. Claude Code re-runs the script and retries with its fresh output, within the full retry budget. When the script itself fails on the re-run, Claude Code shows [Your apiKeyHelper script is failing](#your-apikeyhelper-script-is-failing) instead.

Before v2.1.227, `Connection lost before a response was produced` read `Connection closed while thinking, before producing a response` and `The response stalled before a response was produced` read `Response stalled while thinking, before producing a response`.

Claude Code doesn't retry these failures:

* Most TLS certificate validation failures, such as a TLS-inspecting proxy, a missing `NODE_EXTRA_CA_CERTS` bundle, or an expired certificate. Claude Code reports the error on the first attempt, so you can fix the certificate setup right away; see [SSL certificate errors](#ssl-certificate-errors). Claude Code still retries transient TLS conditions such as a handshake timeout. Before v2.1.199, Claude Code retried certificate failures through the full retry budget before showing the error.
* A server error, dropped connection, or stalled stream that arrives after Claude has completed a block of text or a tool call, or has started one after finishing its thinking, but before it finishes the response. Claude Code doesn't re-run the request, because that could execute the same tool calls twice. It keeps what Claude completed, runs any tool calls Claude finished, and continues the turn from their results. For what you see in an interactive session and in a non-interactive one, read [The response above may be incomplete](#the-response-above-may-be-incomplete). Before v2.1.199, Claude Code discarded the partial output and reported the whole turn as an error when a server error arrived mid-stream.
* A server error, dropped connection, or stalled stream after Claude has finished the response. Claude Code keeps the complete response and ends the turn normally.
* An [Amazon Bedrock streaming response with an unexpected content-type](#bedrock-streaming-response-has-an-unexpected-content-type), because the gateway or proxy rewriting the response would rewrite the retry the same way. Requires Claude Code v2.1.208 or later.
* A non-streaming retry of a failed streaming request that gets a success status but [no Claude API message in the body](#api-returned-an-empty-or-malformed-response). Claude Code ends the turn with that error.
* A request that your organization's policy check denied, which surfaces as an `API Error:` line carrying the denial message. Your organization's administrators set up the check with [Inference hooks](https://platform.claude.com/docs/en/manage-claude/inference-hooks), a Claude Enterprise feature, and the message ends with the instructions they configured, or by default tells you to contact them. Claude Code doesn't re-send the denied request to the same model or to a [fallback model](/docs/en/model-config#fallback-model-chains), because the denial is about the request's content rather than the model. Before v2.1.239, Claude Code could re-send a denied request, without streaming or on a configured fallback model, before showing you the denial.

### What you see while Claude Code retries or waits

While retrying, the spinner shows a `retrying in Ns · attempt x/y` countdown after an error label. The label names the reason right away when the network is down or you hit your plan's usage limit. For most other errors it reads `API error` and names the reason from the third attempt, or from the final attempt when `CLAUDE_CODE_MAX_RETRIES` allows fewer than three.

As of v2.1.198, the usual spinner tip is suppressed during retries. Once the error reason is revealed, if the failure is a 529 overload the line below the countdown also names where to check service status: `status.claude.com` on the Anthropic API, or the provider or gateway host named in the message on other configurations.

#### Waiting for API response

The `Waiting for API response · will retry in … · check your network` banner means that Claude Code has waited at least 20 seconds without receiving any data for a request. The request hasn't failed yet: the countdown runs to the point where Claude Code aborts the stalled connection. If the abort happens:

* Before Claude has completed a block of text or a tool call, or started one after finishing its thinking, Claude Code retries the request or ends the turn with an error. [Automatic retries](#automatic-retries) says which stalls it retries and how many times.
* After Claude has completed a block of text or a tool call, or started one after finishing its thinking, but before Claude has finished the response, Claude Code keeps what Claude completed, continues the turn from any tool calls Claude finished, and shows [The response above may be incomplete](#the-response-above-may-be-incomplete). In a non-interactive session, and for a subagent's response in any session, Claude Code may first prompt Claude to continue the response; that entry says when it does and when you still see the notice there.
* After Claude finished the response, Claude Code ends the turn normally.

The banner clears on its own once data resumes or a retry succeeds. If it reappears on every attempt, treat it as a [network issue](#unable-to-connect-to-api). If you connect through a gateway, see [The waiting banner comes and goes behind a gateway](#waiting-banner-behind-a-gateway). Before v2.1.185, the banner appeared after 10 seconds with different wording.

#### The waiting banner comes and goes behind a gateway

If the `Waiting for API response` banner comes and goes while Claude thinks and you connect through a gateway, [update Claude Code](/docs/en/setup#update-claude-code) to v2.1.309 or later. The banner appears after 45 seconds without data on these connections:

* [`ANTHROPIC_BASE_URL`](/docs/en/env-vars) set to a host other than the Anthropic API, such as an [LLM gateway](/docs/en/llm-gateway)
* A [Claude apps gateway](/docs/en/claude-apps-gateway) session
* [Claude Platform on AWS](/docs/en/claude-platform-on-aws) with `ANTHROPIC_AWS_BASE_URL` set

Before v2.1.309, the banner appeared after 20 seconds on these connections.

### Tune retry behavior

You can tune retry behavior with these environment variables:

| Variable | Default | Effect |
| :- | :- | :- |
| [`CLAUDE_CODE_MAX_RETRIES`](/docs/en/env-vars) | 10 | Number of retry attempts, capped at 15. Lower it to surface failures faster in scripts. With `CLAUDE_CODE_RETRY_WATCHDOG` set on v2.1.199 or later, the cap doesn't apply, and the default for transient errors other than capacity errors is 300. |
| [`CLAUDE_CODE_RETRY_WATCHDOG`](/docs/en/env-vars) | unset | Set to `1` in unattended sessions such as CI jobs to keep retrying `429` and `529` capacity errors past `CLAUDE_CODE_MAX_RETRIES`. For exceptions, see [When the retry watchdog stops retrying](#when-the-retry-watchdog-stops-retrying). For fast mode requests, see [Handle rate limits](/docs/en/fast-mode#handle-rate-limits). |
| [`CLAUDE_CODE_RETRY_WATCHDOG_MAX_WAIT_MS`](/docs/en/env-vars) | unset | Maximum time in milliseconds that each API request spends waiting out `429` and `529` capacity errors when `CLAUDE_CODE_RETRY_WATCHDOG` is set. When unset, the wait has no limit. Requires Claude Code v2.1.295 or later. |
| `CLAUDE_CODE_RETRY_WATCHDOG_MAX_USAGE_LIMIT_WAIT_MS` | no cap | With `CLAUDE_CODE_RETRY_WATCHDOG` set, the longest time in milliseconds one request waits for your plan's [usage limit](#youve-hit-your-session-limit), such as the session or weekly limit, to reset. When the reset is further away than this cap, the request fails at once, unless usage credits have room or the API couldn't check them. In those cases it's retried, and fails if the cap passes before it succeeds. Requires Claude Code v2.1.301 or later. |
| [`CLAUDE_CODE_RETRY_WATCHDOG_USAGE_LIMIT_RECHECK_MS`](/docs/en/env-vars) | unset | Minimum interval in milliseconds between checks of whether a [usage limit](#youve-hit-your-session-limit) was already lifted, while a request waits for that limit to reset with `CLAUDE_CODE_RETRY_WATCHDOG` set. When a check finds the limit lifted, the request goes out at once. Give plain digits from `60000` to `10800000`. When unset or outside that range, no checks are made. For when Claude Code skips these checks, see the [environment variables reference](/docs/en/env-vars). Requires Claude Code v2.1.305 or later. |
| `CLAUDE_CODE_RETRY_WATCHDOG_MAX_SUBAGENT_MODEL_LIMIT_WAIT_MS` | no cap | With `CLAUDE_CODE_RETRY_WATCHDOG` set, the longest time in milliseconds a subagent's request waits for a per-model [weekly limit](#youve-hit-your-session-limit) such as the Opus limit to reset. On a Fable model, the cap also covers the session and weekly limits. The request fails or retries as the `CLAUDE_CODE_RETRY_WATCHDOG_MAX_USAGE_LIMIT_WAIT_MS` row describes. If you set both variables, the lower cap applies. Requires Claude Code v2.1.336 or later. |
| [`CLAUDE_CODE_OVERLOADED_RETRY_BASE_DELAY_MS`](/docs/en/env-vars) | 500 | Starting delay in milliseconds of the backoff between retries of a request that the API rejects with a `529` overloaded error. Raise it, up to 32000, to spread the retries over a longer window when the API is at capacity. Has no effect when `CLAUDE_CODE_RETRY_WATCHDOG` is set to `1`, or when the rejected request was sent in [fast mode](/docs/en/fast-mode#handle-rate-limits). Requires Claude Code v2.1.292 or later. |
| [`CLAUDE_CODE_OVERLOADED_RETRY_MAX_DELAY_MS`](/docs/en/env-vars) | 32000 | Ceiling in milliseconds on the backoff between retries of a request that the API rejects with a `529` overloaded error. Raise it, up to 300000, so that later retries keep spreading apart when the API is at capacity. Values above 64000 require v2.1.323 or later. Has no effect in the same cases as `CLAUDE_CODE_OVERLOADED_RETRY_BASE_DELAY_MS`. Requires Claude Code v2.1.296 or later. |
| [`API_TIMEOUT_MS`](/docs/en/env-vars) | 600000 | Time in milliseconds that each request attempt has to receive its response headers. It doesn't limit how long a streaming response runs after that. Raise it for slow networks or proxies. For how it caps the first-byte deadline, see [No response from API](#no-response-from-api). |
| [`CLAUDE_CODE_NONSTREAMING_TIMEOUT_RETRIES`](/docs/en/env-vars) | unset | Limit on re-sends of a [non-streaming request](#streaming-response-ended-before-any-complete-data-was-received) that times out. At the limit, the request fails. A response from Claude that takes longer than the timeout to generate times out again on every re-send, so set a low number such as `0` to fail sooner. For each attempt's timeout, see [How long a non-streaming attempt waits](#how-long-a-non-streaming-attempt-waits). Requires Claude Code v2.1.285 or later. |
| [`CLAUDE_STREAM_FIRST_BYTE_TIMEOUT_MS`](/docs/en/env-vars) | unset | Deadline in milliseconds for the first response byte of a streaming request. Requires Claude Code v2.1.242 or later. For how Claude Code picks the deadline when this is unset, see [No response from API](#no-response-from-api). |

#### When the retry watchdog stops retrying

With `CLAUDE_CODE_RETRY_WATCHDOG` set, Claude Code stops retrying a request outside fast mode on responses such as these:

* **Spend limit**: a `429` for a [usage-credit spend limit](#youve-hit-your-monthly-spend-limit), or for a [gateway spend cap](#spend-limit-reached) that resets on a schedule.
* **Exhausted [usage credits](/docs/en/costs#add-usage-credits-to-your-subscription)**: an out-of-credits `429` with no `anthropic-ratelimit-unified-overage-status` or `anthropic-ratelimit-unified-representative-claim` header.
* **Marked not retryable**: a `429` or `529` with the [`x-should-retry: false`](/docs/en/llm-gateway-protocol#response-headers) header. Claude Code still retries the request when the API couldn't check your usage credits.

The spend limit and usage credit cases require Claude Code v2.1.239 or later. The `x-should-retry` case requires v2.1.311 or later.

#### How long a non-streaming attempt waits

A non-streaming attempt ends at its request timeout or at the body idle timeout, whichever comes first:

* **Request timeout**: `API_TIMEOUT_MS` when you set a positive value, otherwise 300 seconds in a local session.
* **[Body idle timeout](/docs/en/network-config#streaming-idle-watchdogs) where it runs**: by default, 5 to 6 minutes without a response, however high you set `API_TIMEOUT_MS`.

## Server errors

Most of these errors come from the inference provider: Anthropic's service on the Anthropic API, and the service behind that provider's endpoint on Amazon Bedrock, Google Cloud's Agent Platform, Microsoft Foundry, or a custom gateway. [Auto mode cannot determine the safety of an action](#auto-mode-cannot-determine-the-safety-of-an-action) and [Agent terminated early due to an API error](#agent-terminated-early-due-to-an-api-error) also cover causes on your side, such as an Amazon Bedrock account that can't invoke the classifier model or a subagent that hit a usage limit.

### API Error: 500 Internal server error

The request failed with a 5xx server error.

The example below shows a 500 response on the Anthropic API:

```text theme={null}
API Error: 500 Internal server error. This is a server-side issue, usually temporary — try again in a moment. If it persists, check https://status.claude.com.
```

The trailing sentence names where to check service health and varies by provider. Amazon Bedrock, Google Cloud's Agent Platform, and Microsoft Foundry configurations name that provider's service status. A custom `ANTHROPIC_BASE_URL` names the gateway host.

When a proxy, load balancer, or gateway answers with an HTML error page, the message shows the status code and the page's title, such as `API Error: 502 Bad Gateway`. For a page with no title, the message shows the status code and its standard name instead. Before v2.1.281, the status code was dropped when the page had a title, and the page's raw markup was printed when it had none.

**What to do:**

* Check [status.claude.com](https://status.claude.com), or the provider status page named in the message, for active incidents
* Wait a minute, then send your message again. Your original message is still in the conversation, so for a long prompt you can type `try again` instead of pasting the whole thing.
* If [`ANTHROPIC_BASE_URL`](/docs/en/env-vars) points at an [LLM gateway](/docs/en/llm-gateway) and every request fails this way, check that your gateway and its upstream accept [tool search](/docs/en/mcp#tool-search-through-a-gateway) fields. By default, Claude Code sends `defer_loading` tool fields and `tool_reference` blocks, with the `anthropic-beta` header that enables them. Before v2.1.304, tool search was off behind a gateway unless you turned it on with `ENABLE_TOOL_SEARCH`.
* If the error persists with no posted incident, run `/feedback` so Anthropic can investigate with your request details. See [Report an error](#report-an-error) if `/feedback` is unavailable in your environment.

### API Error: Repeated 529 Overloaded errors

The API is temporarily at capacity across all users. Claude Code has already retried several times before showing this message:

```text theme={null}
API Error: Repeated 529 Overloaded errors. The API is at capacity — this is usually temporary. Try again in a moment. If it persists, check https://status.claude.com.
```

The trailing sentence varies by provider in the same way as the 500 error above.

A 529 is not your usage limit and doesn't count against your quota.

**What to do:**

* Check [status.claude.com](https://status.claude.com), or the provider status page named in the message, for capacity notices
* Try again in a few minutes
* Run `/model` and switch to a different model to keep working, since capacity is tracked per model. Claude Code prompts you to do this when one model is under particularly high load, for example `Opus is experiencing high load, please use /model to switch to Sonnet`. On Fable models the message names Fable.

  In a session the Claude Desktop app runs, such as the Code tab or Cowork, the message reads `Opus is experiencing high load. Switch to Sonnet.` and you switch models with the app's model picker.

### Request timed out

The API didn't respond before the connection deadline.

```text theme={null}
Request timed out
```

The default request timeout is 10 minutes. If you set [`API_TIMEOUT_MS`](/docs/en/env-vars) to `0`, this request timeout is off. The [first-byte deadline](#no-response-from-api) and the body idle timeout don't turn off when you set `0`, so a streaming request still runs under [whichever of them apply to your connection](/docs/en/network-config#streaming-idle-watchdogs). A non-streaming attempt keeps its 300-second limit in a local session and can still end with this message.

**What to do:**

* If every request fails with this message and you set `API_TIMEOUT_MS` to `0`, check `claude --version`. On a version before v2.1.305, update Claude Code or set a positive value.
* Retry the request
* If the message continues past `Request timed out` and names an [environment variable](/docs/en/env-vars#set-environment-variables), do what the message says. `No data arrived` means the [body idle timeout](/docs/en/network-config#streaming-idle-watchdogs) ended the request.
* With a slow network or proxy on a version before v2.1.328, raise [`API_TIMEOUT_MS`](#tune-retry-behavior). If the request still times out, [update to v2.1.328 or later](/docs/en/setup#update-claude-code) and set any variable the next timeout message names. If you can't update, set [`API_FORCE_IDLE_TIMEOUT`](/docs/en/env-vars) to `0`.
* If timeouts are frequent and your network is otherwise healthy, see [Network and connection errors](#network-and-connection-errors) below

### No response from API

Claude Code sent a streaming request, and the API returned no response headers within the deadline for the first byte. Claude Code aborts such a request rather than wait for the full `API_TIMEOUT_MS` request timeout, and sends it again if the [retry budget](#tune-retry-behavior) allows. When the deadline passes for the retry too, the turn ends with this message, which shows how long each attempt waited.

If you set [`CLAUDE_CODE_RETRY_WATCHDOG`](/docs/en/env-vars), Claude Code keeps retrying under the budget described in [Tune retry behavior](#tune-retry-behavior) instead of ending the turn.

```text theme={null}
API Error: No response from API (waited 3m, then 10m on the retry). If a proxy or gateway on your network holds responses until they complete, raise API_TIMEOUT_MS or CLAUDE_STREAM_FIRST_BYTE_TIMEOUT_MS to wait longer.
```

Claude Code sets the first attempt's wait for response headers and the retry's wait separately:

* **First attempt**: [`CLAUDE_STREAM_FIRST_BYTE_TIMEOUT_MS`](/docs/en/env-vars) when you set it to 1 or more, clamped to between 10 seconds and 30 minutes, plus one second for every 32KB of request body. Otherwise, see [Streaming idle watchdogs](/docs/en/network-config#streaming-idle-watchdogs) for the default and the variables that change it.
* **Retry**: one second less than `API_TIMEOUT_MS`, just under 10 minutes by default, so that the retry can outlast a proxy or gateway that holds the response until generation completes. On Amazon Bedrock, the retry uses the same deadline as the first attempt, and the message shows one duration instead of two.

  Except on Amazon Bedrock, if you set `API_TIMEOUT_MS` to `0`, the retry waits 10 minutes plus one second per 32KB, or as long as the first attempt if that's longer.

Neither wait exceeds one second less than a positive `API_TIMEOUT_MS`, and a positive `API_TIMEOUT_MS` under 11 seconds turns the deadline off. The byte-level watchdog starts only once the response headers arrive, so a response that stops sending bytes after that follows the [stalled-stream rules](#automatic-retries) instead of this deadline.

In a [Claude apps gateway](/docs/en/claude-apps-gateway) session, this deadline runs only when you [turn it on](/docs/en/claude-apps-gateway-deploy#retry-an-unanswered-request-sooner-with-the-first-byte-deadline) by setting `CLAUDE_STREAM_FIRST_BYTE_TIMEOUT_MS` to `1` or more.

**What to do:**

* Send your message again. Your original message is still in the conversation, so for a long prompt you can type `try again` instead of pasting the whole thing.
* If it repeats, treat it as a [network or proxy problem](#unable-to-connect-to-api).
* If a proxy or gateway on your network holds responses until they complete, raise `API_TIMEOUT_MS` so the retry waits longer. On Amazon Bedrock, raise `CLAUDE_STREAM_FIRST_BYTE_TIMEOUT_MS` as well.
* If the first attempt keeps timing out and the retry then succeeds, raise `CLAUDE_STREAM_FIRST_BYTE_TIMEOUT_MS` so the first attempt waits long enough too.

Before v2.1.242, Claude Code waited for the full `API_TIMEOUT_MS` request timeout, 10 minutes by default, before failing an unanswered streaming request. Before v2.1.261, the retry waited the same deadline as the first attempt and the message showed no durations. Before v2.1.307, Claude Code ignored `CLAUDE_STREAM_FIRST_BYTE_TIMEOUT_MS` in a Claude apps gateway session.

### The response above may be incomplete

A streaming request failed while the response was still in progress, after Claude had completed a block of text or a tool call, or had started one after finishing its thinking. Re-sending the request could run the same tool calls twice, so Claude Code keeps the output Claude completed and appends this notice instead of discarding the turn. Which variant you see names the cause:

```text theme={null}
API Error: Server error mid-response. The response above may be incomplete.
API Error: Connection lost mid-response. The response above may be incomplete.
API Error: Your computer went to sleep mid-response. The response above may be incomplete.
API Error: The response stopped arriving. The response above may be incomplete.
API Error: Part of the response never arrived. The response above may be incomplete.
API Error: The response stream was malformed. The response above may be incomplete.
```

* `Server error mid-response`: a mid-stream overloaded or 5xx server error. This variant requires Claude Code v2.1.199 or later; before then that case discarded the partial output and reported the whole turn as an error.
* `Connection lost mid-response`: the connection dropped. You also see this variant when a proxy or gateway ends the response body cleanly before the response has finished.
* `Your computer went to sleep mid-response`: Claude Code detected that your computer went to sleep while the response was streaming. Once your computer wakes, Claude Code treats the connection as broken and stops reading from it.
* `Part of the response never arrived`: a stream event was dropped between the API and Claude Code, so a later event referenced content that never arrived. Before v2.1.281, this case ended the turn with `API Error: Content block not found`.
* `The response stream was malformed`: an event arrived for a content block that had already finished, or an event arrived damaged. A damaged event is one whose data isn't valid JSON, whose content is missing, or whose content doesn't match the event's type. Before v2.1.284, the parser's raw error, such as one beginning `API Error: JSON Parse error`, appeared instead when an event with invalid JSON arrived after Claude had completed its thinking, a block of text, or a tool call.
* `The response stopped arriving`: the connection stayed open but stopped delivering data, so the streaming idle watchdog aborted it. Before v2.1.222, Claude Code could also report this failure on [gateway](/docs/en/gateways) connections reached through `ANTHROPIC_BASE_URL` or `ANTHROPIC_AWS_BASE_URL` while the server's keep-alive pings were still arriving, because it counted only parsed response events there; upgrading stops those spurious timeouts on those routes. Gateways reached through a provider base URL such as `ANTHROPIC_BEDROCK_BASE_URL` aren't wrapped by the byte watchdog; see [Streaming idle watchdogs](/docs/en/network-config#streaming-idle-watchdogs).

Before v2.1.227, `Connection lost mid-response` read `Connection closed mid-response` and `The response stopped arriving` read `Response stalled mid-stream`.

When a dropped, duplicated, or damaged stream event arrives before Claude has started any text or tool call, you don't see this notice:

* If Claude had completed only its thinking, Claude Code re-issues the request. When the re-issued streams break the same way, the turn ends with `Part of the response never arrived and no response was produced. Try again.` or `The response stream was malformed and no response was produced. Try again.`
* If nothing had completed, Claude Code re-sends the request without streaming instead. If you turned that fallback off with [`CLAUDE_CODE_DISABLE_NONSTREAMING_FALLBACK`](/docs/en/env-vars), the turn ends with `API Error: Content block not found` for a dropped event or `API Error: Content block already closed` for a duplicated one. For a damaged event with the fallback off, the turn ends with `API Error: Stream event unreadable` or the parser's raw error.

In four cases, Claude Code handles the failure without showing this notice right away:

* Earlier in the response, Claude Code either retries the failure or ends the turn with a different error. See [Automatic retries](#automatic-retries).
* When a server error, dropped connection, or stall happens after Claude has finished the response, Claude Code keeps the complete response and ends the turn normally. Before v2.1.222, Claude Code showed this notice when the connection dropped or stalled after the response finished, and reported the turn as an error.
* In a [non-interactive session](/docs/en/headless), when a cut-off response in the main conversation contains text but no tool calls, the turn continues from the partial output. You see this notice for such a response only once Claude Code has used up those continuations.

  Non-interactive sessions include `-p` runs, [Agent SDK](/docs/en/agent-sdk/overview) runs, and [cloud sessions](/docs/en/claude-code-on-the-web). Before v2.1.246, Claude Code ended a non-interactive turn with this notice on the first cut-off.
* In a [subagent](/docs/en/sub-agents#api-errors-in-subagents), whether the session is interactive or not: when its cut-off response contains text but no tool calls, Claude Code prompts the subagent to continue. The notice becomes the subagent's last message only once those continuations are used up. Before v2.1.257, a subagent showed this notice on the first cut-off.

**What to do:**

* In an interactive session, reply with `continue`.
* In [non-interactive mode](/docs/en/headless) (`-p`):
  * With the default text output, Claude Code prints the last block of text it still holds from earlier in the turn, followed by this message. When it holds none, Claude Code prints this message alone, for example because Claude Code compacted the conversation mid-turn and cleared that text. Before v2.1.219, Claude Code printed only this message in `-p` text output and dropped the response it had already produced.
  * With `--output-format json` or `stream-json`, Claude Code reports this message in the `result` field.
  * To continue the turn once the connection is stable, resume the session and send `continue` as described in [Continue conversations](/docs/en/headless#continue-conversations).

### Auto mode cannot determine the safety of an action

The model that [auto mode](/docs/en/permission-modes#eliminate-prompts-with-auto-mode) uses to classify actions couldn't produce a decision, so auto mode didn't approve the action automatically. The message you see depends on how the classifier failed.

When the classifier model is unavailable:

```text theme={null}
<model> is temporarily unavailable, so auto mode cannot determine the safety of <tool> right now. Wait a moment and then try this action again.
```

In an interactive session, a dim `Not run · auto mode's check had no usable answer` row appears under the tool call instead of this message. The row can also replace a message saying [the server gave no verdict](#the-server-returned-no-safety-verdict) or, outside a remote session, one starting `Auto mode could not evaluate`. Press `Ctrl+O` to read its message in the [transcript viewer](/docs/en/interactive-mode#transcript-viewer). Before v2.1.296, the message appeared as a red error.

When Claude Code can determine the failure category, it names the category in parentheses after `temporarily unavailable`, for example `<model> is temporarily unavailable (rate-limited), so auto mode cannot determine the safety of <tool> right now`. The categories are `(rate-limited)`, `(overloaded)`, `(server error)`, `(timed out)`, and `(connection failed)`. If `(timed out)` or `(connection failed)` repeats, check your connection; see [Unable to connect to API](#unable-to-connect-to-api). Before v2.1.229, the message never named a category and read `Wait briefly and then try this action again`.

**What to do:**

* Retry after a few seconds; Claude sees the same message and usually retries on its own. A transient failure is unrelated to [auto mode eligibility](/docs/en/permission-modes#eliminate-prompts-with-auto-mode); you don't need to change settings
* If retries keep failing, continue with read-only tasks and come back to the blocked action later
* On Amazon Bedrock, if the message returns on every retry, check that your account can invoke the model it names: for standard Amazon Bedrock models, confirm your [IAM policy](/docs/en/amazon-bedrock#iam-configuration) allows invoking it; for Mantle model IDs, [contact your AWS account team](/docs/en/amazon-bedrock#mantle-endpoint-errors)
* If the message returns on every retry and names the model you set in [`CLAUDE_CODE_AUTO_MODE_MODEL`](/docs/en/permission-modes#choose-the-classifier-model), check that the API or cloud provider your session runs on serves that model ID. If it doesn't, set the variable to a model ID it serves, or unset the variable to use the [default classifier model](/docs/en/permission-modes#default-classifier-model).

When a classifier request fails because your OAuth token expired or was rotated by another session, Claude Code refreshes the token and retries the request once, so a routine token expiry doesn't surface as this message. Before v2.1.216, an expired or rotated token failed each classifier request, and auto mode denied every checked action with this message until the token was refreshed.

When the classifier returned an unparseable response:

```text theme={null}
Auto mode could not evaluate this action and is blocking it for safety — run with --debug for details
```

**What to do:**

* Retry the action; this usually succeeds on the next attempt
* Run `claude --debug` and repeat the action for details in the debug log

When a separate API safety check blocked the classifier request because of earlier conversation content:

```text theme={null}
Auto mode could not evaluate this action and is blocking it for safety — a safety check separate from auto mode blocked this request because of earlier conversation content — it isn't about the action itself — run with --debug for details
```

Claude Code denies the action but tells Claude this isn't a judgment that the action is unsafe, and to continue with other tasks rather than retry. These denials don't count toward [auto mode's pause thresholds](/docs/en/permission-modes#when-auto-mode-falls-back). In a [non-interactive](/docs/en/headless) `-p` run with [`permissions.denyInsteadOfPrompting`](/docs/en/settings-reference#permissions-denyinsteadofprompting) off, Claude receives either an error result or that denial:

* If a [background subagent](/docs/en/sub-agents#run-subagents-in-foreground-or-background) in a `-p` run requested it, the action can fail instead. Its error result contains `Agent aborted: auto mode classifier request refused by the safety safeguard in headless mode`, and the subagent keeps going
* Everywhere else, including interactive sessions and the main conversation of a `-p` run, Claude Code returns that denial to Claude

Before v2.1.225, Claude Code counted these refusals toward the pause thresholds and returned the same rejection message as a genuine classifier block.

**What to do:**

* This is not a decision about your action. Content already in your conversation triggered a safety filter on the API when auto mode sent the conversation to the classifier
* Retrying will not help; the same conversation content will trigger the filter again
* In an interactive session, switch to a different [permission mode](/docs/en/permission-modes) so you can approve the action when prompted
* Start a fresh conversation without the triggering content

When the conversation is too long for Claude Code's classifier request and Claude Code can't [compact it on its own](#was-not-reviewed-and-did-not-run):

```text theme={null}
Auto mode classifier transcript exceeded context window — falling back to manual approval (try /compact to reduce conversation size)
```

What happens to the action depends on where Claude requested it:

* In an interactive session, auto mode falls back to a normal permission prompt for that action so you can approve or deny it manually
* If your `-p` run has no [permission host](/docs/en/headless#turn-off-permission-prompts-in-unattended-runs) to answer prompts, allow the action with a [PermissionRequest hook](/docs/en/hooks#permissionrequest), or it doesn't run
* If a [background subagent](/docs/en/sub-agents#run-subagents-in-foreground-or-background) in that run requested it, the action can fail instead. Its error result contains `Agent aborted: auto mode classifier transcript exceeded context window in headless mode`, and the subagent and the run keep going

**What to do:**

* In an interactive session, approve or deny the action in the prompt that appears
* In an interactive session, run `/compact` to reduce the conversation size so subsequent actions fit within the classifier window again

### The server returned no safety verdict

If an auto mode denial says `gave no verdict`, Claude Code had no usable verdict from [server-side classifier review](/docs/en/permission-modes#server-side-classifier-review) for the action.

The denial names a category in parentheses when Claude Code can determine one, such as `(timed out)`:

```text theme={null}
The server-side auto mode classifier gave no verdict (timed out), so auto mode cannot determine the safety of <tool>.
```

The rest of the message tells Claude whether one retry can help. Before some of these denials, Claude Code waits so that Claude's next attempt doesn't follow at once. During the wait in an interactive session, the spinner shows `Auto mode check unavailable` with a countdown, and pressing `Esc` interrupts the turn.

After repeated responses with no verdict, auto mode can stop the turn with this message:

```text theme={null}
Auto mode is unavailable — the server returned no safety verdict for the last 10 responses, so Claude stopped. Send a message to try again, or switch out of auto mode.
```

The stop message appears in a different place in each kind of session:

* In an interactive session, the message appears as a warning in the transcript and the turn ends
* In a [non-interactive](/docs/en/headless) `-p` run, the run ends and reports an execution error. With the default text output, the message prints on stderr.
* When a [subagent](/docs/en/sub-agents) hit the limit, the subagent stops before finishing, and Claude receives whatever it produced with a note that auto mode stopped it

**What to do:**

* In an interactive session, press `Ctrl+O` to read the denial text in the [transcript viewer](/docs/en/interactive-mode#transcript-viewer).
* If the denial names `(the conversation is too long for the check)`, run `/compact` at the Claude Code prompt to shorten the conversation. Until the conversation is shorter, sending another message gets the same denial. If you turned [auto-compact](/docs/en/settings-reference#autocompactenabled) off, turn it back on so Claude Code compacts on its own next time.
* Send another message to have Claude try again. The count of responses starts over.
* If the stop repeats and your requests go through an [LLM gateway or proxy](/docs/en/llm-gateway), check whether it cuts streaming responses short or rewrites them. [Server-side classifier review](/docs/en/permission-modes#server-side-classifier-review) says which gateway behavior causes denials, and the [gateway compatibility guide](/docs/en/llm-gateway-protocol#feature-pass-through) lists what to pass through unchanged.
* To approve the actions yourself instead, [switch out of auto mode](/docs/en/permission-modes#switch-permission-modes). For `-p` runs, see [Auto-approve tools](/docs/en/headless#auto-approve-tools).

Before v2.1.280, Claude Code denied each action from a response without a verdict immediately and never stopped the turn.

Before v2.1.302, on a direct connection to the Anthropic API, Claude Code didn't compact a conversation that had grown too long for the server's check.

#### `a hook changed this call's input after auto mode reviewed it`

This denial means a hook or mod [changed the call's input](/docs/en/hooks#pretooluse-updatedinput-in-auto-mode) after the server reviewed it, so the review doesn't cover what would run. It isn't a judgment that the action is unsafe.

Later calls in the same Claude response can be denied with this reason:

```text theme={null}
another call in this response was changed after auto mode reviewed it, or could not be confirmed unchanged
```

Claude can then issue each denied call again so the server reviews it. If a permission prompt opens, answer it. You don't need to do anything else unless Claude says in its reply that auto mode couldn't check the call. Then stop the change or approve the call yourself, and ask Claude to try the call again:

* **Stop the change**: turn off the [hook](/docs/en/hooks#disable-or-remove-hooks) or [mod](/docs/en/plugins/mods/overview#turn-mods-on-or-off) that changed the call or an earlier call in the same Claude response, or ask your administrator to turn it off. To look for a hook, run [`/hooks`](/docs/en/hooks#the-%2Fhooks-menu) at the Claude Code prompt. In a terminal session, run `/plugin` to see the active mods.
* **Approve the call yourself**: [switch to Manual mode](/docs/en/permission-modes#switch-permission-modes)

### Was not reviewed and did not run

A `was not reviewed and did not run` denial means the conversation is too long for the [auto mode](/docs/en/permission-modes#eliminate-prompts-with-auto-mode) classifier to check the action, so the action didn't run. Claude Code returns this message to Claude:

```text theme={null}
<tool> was not reviewed and did not run: the conversation is too long for auto mode's classifier. Claude Code will try to compact the conversation before the next request; if this action is still needed after that, issue it again and it will be reviewed normally.
```

If the compaction fails, later actions the classifier can't check get one of two other messages:

* A [`gave no verdict (the conversation is too long for the check)`](#the-server-returned-no-safety-verdict) denial
* The [`Auto mode classifier transcript exceeded context window`](#auto-mode-cannot-determine-the-safety-of-an-action) message

**What to do:**

* If the compaction the message announces succeeds, you don't need to do anything.
* If you see either of those two messages, run `/compact` at the Claude Code prompt to shorten the conversation yourself. If you turned [auto-compact](/docs/en/settings-reference#autocompactenabled) off, turn it back on so Claude Code compacts on its own next time.

### Agent terminated early due to an API error

A [subagent](/docs/en/sub-agents)'s API request failed terminally, for example because a usage limit was reached or retries for a server error ran out, so the subagent stopped before finishing its task. This message requires Claude Code v2.1.199 or later; before then the API error text was returned to Claude as if it were the subagent's result.

```text theme={null}
Agent terminated early due to an API error: <error detail>
```

**What to do:**

* Match the error detail after the colon to its own section on this page, such as [Usage limits](#usage-limits) or [Server errors](#server-errors), and follow that section's steps
* Once the underlying error clears, ask Claude to retry the task or [resume the subagent](/docs/en/sub-agents#resume-subagents)

When a rate limit, overload, or server error interrupts a foreground subagent that already produced text output, Claude receives that partial output marked as incomplete instead of this error. A subagent whose only output was tool calls gets this error too; in v2.1.199 that shape returned an empty partial result instead. See [API errors in subagents](/docs/en/sub-agents#api-errors-in-subagents).

## Usage limits

Most errors in this section mean a quota tied to your account or plan has been reached. Three work differently: [`Server is temporarily limiting requests`](#server-is-temporarily-limiting-requests) is a server-side throttle unrelated to your plan quota, [`Usage credits required for 1M context`](#usage-credits-required-for-1m-context) is an entitlement check rather than an exhausted quota, and [`The prompt to confirm went unanswered`](#the-prompt-to-confirm-went-unanswered) means a usage-credits consent prompt closed unanswered, whether or not a quota was reached.

### You've hit your session limit

Subscription plans include a rolling usage allowance. When it runs out you see one of these messages:

```text theme={null}
You've hit your session limit · resets 3:45pm
You've hit your weekly limit · resets Mon 12:00am
You've hit your Opus limit · resets 3:45pm
You've hit your Sonnet limit · resets 3:45pm
```

Claude Code blocks further requests until the reset time shown in the message. The session and weekly limits are shared across all models, so switching models doesn't restore access. The Opus and Sonnet limits each apply only to requests to that model family, so switching to a model outside the family with `/model` keeps you working.

In an interactive session signed in with a claude.ai subscription, Claude Code can also wait in the open session and continue the interrupted task shortly after the reset. See [Wait for a usage limit to reset](/docs/en/interactive-mode#wait-for-a-usage-limit-to-reset) for what you see, how to start or cancel a wait, and how to turn automatic continue off. Before v2.1.234, Claude Code didn't offer this wait.

Usage counts against the session and weekly allowances at the same time. A single burst of heavy activity, such as a large workflow fanout, can exhaust the weekly allowance before the session window resets.

**What to do:**

* Wait for the reset time shown in the error
* In the Code tab of the [Desktop app](/docs/en/desktop), the session-limit card offers an **Auto-continue when limits reset** checkbox. When it's checked, the Desktop app retries the interrupted turn after the reset and shows the retry time on the card. To turn automatic continue off, uncheck the checkbox, and also [turn it off in the CLI](/docs/en/interactive-mode#turn-automatic-continue-off).
* For the Opus or Sonnet limit, run `/model` and switch to a model outside that family to keep working. Each model has its own prompt cache, so the next request re-reads the whole conversation with no cache hits; see [Switching models](/docs/en/prompt-caching#switching-models)
* Run `/usage` to see your plan limits and when they reset
* Run `/usage-credits` to buy additional usage on Pro, Max, and Ultra, or to request it from your admin on Team and Enterprise. See [usage credits for paid plans](https://support.claude.com/en/articles/12429409-extra-usage-for-paid-claude-plans) for how this is billed.
* To upgrade your plan for higher base limits, see [claude.com/pricing](https://claude.com/pricing)

Before a window runs out, Claude Code can warn you that you've used most of it, with a message such as `You've used 85% of your session limit · resets 3:45pm`. To watch your remaining allowance, add the `rate_limits` fields to a [custom status line](/docs/en/statusline#rate-limit-usage), or in the Desktop app click the [usage ring](/docs/en/desktop#check-usage).

### Usage credits required for 1M context

Your request needs the 1M-token extended context window, and your plan only includes it through usage credits.

```text theme={null}
API Error: Usage credits required for 1M context · run /usage-credits to turn them on (they take effect after you restart Claude Code), or /model to switch to standard context
```

In a session the Claude Desktop app runs, the hint names no commands: it points at the claude.ai usage settings page, or on Team and Enterprise plans says to turn on usage credits at claude.ai/admin-settings/usage or to ask your admin.

This is an entitlement check, not a quota exhaustion. It fires even when your session and weekly allowances have capacity remaining. See [Extended context](/docs/en/model-config#extended-context) for which plans include 1M context directly and which require usage credits.

**What to do:**

The steps below apply when you explicitly selected a `[1m]` model.

* Run `/model` and select a model without the `[1m]` suffix to clear the error
* Where the message names `/usage-credits`, run it to turn on metered billing for the 1M variant on Pro, Max, and Ultra, or to request usage credits from your admin on Team and Enterprise. Once usage credits are on, restart Claude Code or start a new session, whichever the message says. Until then, the session stays at the standard context limit.
* If the error persists after `/model`, a 1M model ID may be set elsewhere. See [Setting your model](/docs/en/model-config#setting-your-model) for the configuration locations to check in priority order.
* To remove 1M variants from the model picker entirely, set [`CLAUDE_CODE_DISABLE_1M_CONTEXT=1`](/docs/en/env-vars)

Before v2.1.268, the message ended with `run /usage-credits to turn them on, or /model to switch to standard context` and didn't mention restarting.

On versions before v2.1.172, the error repeated on every subsequent request including `/compact`; run `/clear` on those versions to recover.

### The prompt to confirm went unanswered

When you dismiss the mid-session [Fable usage-credits consent prompt](/docs/en/model-config#fable-and-usage-credits) or it closes unanswered, Claude Code can end the turn with one of these messages:

```text theme={null}
Fable limit reached · continuing on Fable 5.1 uses usage credits, and the prompt to confirm went unanswered · nothing was sent · answer it where this session is running, or /model to change
Fable 5.1 now uses usage credits · the prompt to confirm went unanswered · nothing was sent · answer it where this session is running, or /model to change
Claude stopped here because Fable 5.1 now requires usage credits.
```

The messages name the session's Fable model, so on Fable 5.2 you see text such as `continuing on Fable 5.2` and `Fable 5.2 now uses usage credits`. With [Remote Control](/docs/en/remote-control) connected, the first two messages can instead end with `Claude stopped here · send a message to be asked again, or switch models`. Before v2.1.257, the first message began `Fable 5 limit reached`.

**What to do:**

* Where the session runs, at the terminal or in the application hosting it, send another prompt and answer the consent prompt when it reappears. For a background session, attach to it from the [agents view](/docs/en/agent-view) first.
* With Remote Control connected to a terminal session, you can also reply from your device and answer the prompt if it appears there
* Run `/model` to switch to a model that doesn't bill usage credits
* To give yourself more time, set [`dialogExpiry`](/docs/en/settings-reference#dialogexpiry) to a longer value or `"never"`

### Server is temporarily limiting requests

The API applied a short-lived throttle that is unrelated to your plan quota.

```text theme={null}
API Error: Server is temporarily limiting requests (not your usage limit)
```

Claude Code tells these apart from your plan limit by the absence of the unified quota headers a real limit response carries. As of v2.1.199 this is [retried automatically](#automatic-retries) with backoff before being shown, whichever way you authenticate. On earlier versions, a session signed in with a claude.ai subscription failed the turn on the first occurrence; only API key and Enterprise sign-ins retried it.

**What to do:**

* Wait briefly and try again
* Check [status.claude.com](https://status.claude.com) if it persists

### Request rejected (429)

Your API provider, gateway, or proxy is limiting requests.

```text theme={null}
API Error: Request rejected (429) · this may be a temporary capacity issue. If it persists, check https://status.claude.com.
```

The trailing sentence names where to check service health and varies by provider. Amazon Bedrock, Google Cloud's Agent Platform, and Microsoft Foundry configurations name that provider's service status instead of the Anthropic status page. A custom `ANTHROPIC_BASE_URL` names the gateway host.

When a proxy, load balancer, or gateway between Claude Code and the API answers with its own HTML 429 page, the text after the `·` is that page's title when it has one, such as `Too Many Requests`. Before v2.1.281, the whole page's markup was printed after the `·`.

**What to do:**

* Run `/status` and confirm the active credential is the one you expect. A stray `ANTHROPIC_API_KEY` in your environment can route requests through a low-tier key instead of your subscription.
* Check your provider console for the active limits and request a higher tier if needed
* For Anthropic API keys, see the [rate limits reference](https://platform.claude.com/docs/en/api/rate-limits) for how tiers work and how to set per-workspace caps
* Reduce concurrency: avoid running many parallel subagents, or switch to a smaller model with `/model` for high-volume scripted runs

### You've hit your monthly spend limit

On a plan with included usage, your request needed [usage credits](https://support.claude.com/en/articles/12429409-extra-usage-for-paid-claude-plans), and those credits have reached a spend limit. A request needs usage credits when one of your plan's usage windows has run out, or when only usage credits pay for the request. One example is a request to a model that [bills to usage credits](/docs/en/model-config#fable-and-usage-credits).

The message names the limit that blocked you, for example:

```text theme={null}
You've hit your monthly spend limit · raise it at https://claude.ai/settings/usage?from=cc_cli_limit_message
You've hit your individual spend limit · ask your admin for a higher limit
You've hit your org's monthly spend limit · visit https://claude.ai/admin-settings/usage to raise it
You've hit your team's shared budget · ask your admin to raise it at https://claude.ai/admin-settings/usage
You've hit your channel's monthly spend limit · an org owner or channel manager can raise it in the channel's Claude settings
```

`team's shared budget` is a pooled budget an admin assigned to a group you belong to; the message doesn't name the group. `channel's monthly spend limit` is the budget of the one Slack channel the session runs in, so your organization may still have budget outside it.

When one of your plan's windows is what ran out, the message also says when that window resets, for example `· your session limit resets 3:45pm`, and access returns then without anyone raising the limit. On organizations with usage-based billing, the message says `usage limit` in place of `spend limit`, as in `You've hit your individual usage limit`.

If you connect through a Claude apps gateway and see lowercase `spend limit reached`, that is your gateway operator's cap instead; see [Spend limit reached](#spend-limit-reached).

**What to do:**

* On Pro, Max, and Ultra, increase your monthly spend limit in [**Settings > Usage**](https://claude.ai/settings/usage) on claude.ai, or run `/usage-credits`
* On Team and Enterprise, increase the limit in [**Organization settings > Usage**](https://claude.ai/admin-settings/usage) if you manage billing, or ask an admin to. `/usage-credits` sends that request to your admin for you
* For a channel's limit, ask an org owner or the channel's manager to raise it on claude.ai. See [Per-channel limits](https://claude.com/docs/claude-tag/admins/set-spend-limit#per-channel-limits) in the Claude Tag documentation
* If the message names a reset time for your plan's window, you can wait for it instead
* Run `/usage` to see your plan's windows and when each resets

### Spend limit reached

You connect through a [Claude apps gateway](/docs/en/claude-apps-gateway) and have reached a [spend cap](/docs/en/claude-apps-gateway-spend-limits) your gateway operator set. The gateway blocks your requests until the operator raises the cap, or until the cap resets if it's above \$0. It marks each blocked `429` response `x-should-retry: false`, so in the terminal Claude Code shows this message without retrying.

```text theme={null}
spend limit reached · resets Nov 30, 4pm (America/Los_Angeles)
```

Check whether the message says when the cap resets:

* **With a reset time**: wait until then
* **With only a reset date, as in `resets Dec 1`**: wait until 00:00 UTC on that date
* **With no time or date**: your cap is \$0, or your gateway runs a version earlier than v2.1.225

From v2.1.225 until v2.1.319 on the gateway server, the message named the cap's period and reset time, as in `spend limit reached (daily; resets 2026-08-09 00:00 UTC)`.

**What to do:**

* Ask your gateway operator to raise the cap if you see no reset time or date, if you're still blocked after it passes, or if you hit the cap routinely

A second gateway message, `This request exceeds your group's budget`, means your group's [pooled budget](/docs/en/claude-apps-gateway-config#pooled-budget-order) is used up. Follow the steps it names:

```text theme={null}
This request exceeds your group's budget. Ask your organization's admins to raise it, or try again after it resets on November 1 at 00:00 UTC.
```

If you see `spend limit unavailable`, the gateway couldn't read its spend records and blocked the request without checking your cap. Tell your gateway operator if you keep seeing it.

### Credit balance is too low

Your Console organization has run out of prepaid credits, or Claude Code is sending your requests with a Console API key when you meant to use your subscription.

```text theme={null}
Credit balance is too low
Credit balance too low · Add funds: https://platform.claude.com/settings/billing
```

**What to do:**

* If you have a Pro, Max, Ultra, Team, or Enterprise plan and see this, run `/status` and check the `API key` row. An approved `ANTHROPIC_API_KEY` in your environment routes requests through that key instead of your subscription. Unset it in the current shell and remove it from your shell profile, then relaunch `claude`. Run `/login` if you haven't signed in with your subscription yet.
* Add credits at [platform.claude.com/settings/billing](https://platform.claude.com/settings/billing), and consider enabling auto-reload there so the balance refills before it hits zero
* Set per-workspace spend caps in the Console to prevent a single project from draining the org balance. See [Manage costs effectively](/docs/en/costs).

### Could not update your spend limit

The server rejected a spend limit change you made.

```text theme={null}
Could not update your spend limit: <reason from the server>
```

If a failure such as a dropped connection comes with no reason from the server, you see a generic `Could not update your spend limit` message. Before v2.1.216, Claude Code showed the generic form for every failure.

If you remove the limit, the generic form starts `Could not remove your spend limit` on v2.1.327 or later.

**What to do:**

* If the message includes a reason, choose a limit that satisfies it, such as a lower amount
* If the message shows only the generic form, retry; the failure may be transient
* If the change keeps failing, make it from your [claude.ai billing settings](https://support.claude.com/en/articles/12429409-extra-usage-for-paid-claude-plans) in the browser instead

## Authentication errors

These errors mean Claude Code cannot prove who you are to the API. Run `/status` at any time to see which credential is currently active.

### Not logged in

No valid credential is available for this session.

```text theme={null}
Not logged in · Please run /login
```

In a session the Claude Desktop app runs, such as the Code tab or Cowork, the message reads `Authentication required · Sign in again to continue`, and you sign in again from the app.

If you sign in with your claude.ai account in another Claude Code window that uses the same [configuration directory](/docs/en/claude-directory), an interactive session showing this message starts using that login on its own. You don't need to restart it.

Before v2.1.286 on macOS, the session could keep showing the message after you signed in from another window. On those versions, restart the session that shows the message.

**What to do:**

* Run `/login` to authenticate with your Claude subscription or Console account
* If you expected an environment variable to authenticate you, confirm `ANTHROPIC_API_KEY` is set and exported in the shell where you launched `claude`
* For CI or automation where interactive login is not possible, configure an [`apiKeyHelper`](/docs/en/settings-reference#apikeyhelper) script that fetches a key at startup
* If `claude -p` jobs exit with this message when someone signs in again to the same claude.ai account and organization, update Claude Code where that sign-in runs. Before v2.1.318, Claude Code removed the stored login during that sign-in, before saving the new one.
* See [Authentication precedence](/docs/en/authentication#authentication-precedence) to understand which credential Claude Code uses when several are present

If you are prompted to log in repeatedly, see [Not logged in or token expired](/docs/en/troubleshoot-install#not-logged-in-or-token-expired) for system clock checks and macOS credential-storage recovery steps.

### Could not resolve authentication method

The session reached the API client without any credential. If an interactive, `-p`, or Agent SDK run showed [Not logged in](#not-logged-in) and this string is in its debug log, follow that entry.

```text theme={null}
Could not resolve authentication method. Expected one of apiKey, authToken, credentials, config, or profile to be set. Or for one of the "X-Api-Key" or "Authorization" headers to be explicitly omitted
```

Before v2.1.174, a background session assigned to an idle pre-initialized worker could fail this way even when valid credentials were configured. Before v2.1.176, a cloud session that sat idle before being claimed could too. Upgrade to recover.

**What to do:**

* Upgrade to v2.1.176 or later if this appears in a background or cloud session and your credentials are already configured
* Confirm `ANTHROPIC_API_KEY`, `CLAUDE_CODE_OAUTH_TOKEN`, or your cloud provider credentials are set in the environment that launches the worker, not only in your interactive shell
* For the Agent SDK, see [authentication setup in the quickstart](/docs/en/agent-sdk/quickstart#setup)
* Run `/status` in an interactive session in the same environment to confirm which credential source resolves

### Invalid API key

The `ANTHROPIC_API_KEY` environment variable or `apiKeyHelper` script returned a key the API rejected, or Claude Code blocked a key from `ANTHROPIC_API_KEY` before sending it.

```text theme={null}
Invalid API key · Fix external API key
```

When the message continues past `Fix external API key` with a description such as `Invalid X-Api-Key header value from ANTHROPIC_API_KEY: it contains a line break at character 41 (120 characters on 2 lines).`, the API never saw the key. Claude Code found a character that HTTP headers can't carry and stopped the request before sending it. See [Invalid request header value](#invalid-request-header-value) for how to read the description and fix the value.

**What to do:**

* Check for typos and confirm the key has not been revoked in the [Console](https://platform.claude.com/settings/keys)
* In the same shell, run `env | grep ANTHROPIC`, or in PowerShell `Get-ChildItem Env:ANTHROPIC*`. Tools like direnv, dotenv shell plugins, and IDE terminals can load a stale key from a `.env` file in your project without you setting it explicitly.
* Unset `ANTHROPIC_API_KEY` and run `/login` to use subscription auth instead
* If the key comes from an [`apiKeyHelper`](/docs/en/settings-reference#apikeyhelper) script, run the script directly to confirm it prints a valid key on stdout
* Run `/status` to confirm which credential source Claude Code is actually using

### Your apiKeyHelper script is failing

Claude Code ran the command in your [`apiKeyHelper`](/docs/en/settings-reference#apikeyhelper) setting and didn't get a key back. Without one, the request reaches the API with a placeholder credential, and the API rejects it with `401`. A panel in the terminal shows which of these happened:

* The command exited with an error or timed out
* The command printed nothing to stdout
* The command printed something besides the key, such as a login banner or a log line. The panel shows `returned output that cannot be used as an API key` and says what's wrong, without repeating the output. Before v2.1.227, Claude Code sent whatever the command printed, after trimming surrounding whitespace.

```text theme={null}
Your apiKeyHelper script is failing · This usually means you need to re-authenticate with your provider · Run /status to see the script's error output
```

In [non-interactive mode](/docs/en/headless), stderr also carries the specific reason, prefixed with `apiKeyHelper failed:`.

Claude Code re-runs the script and retries the request up to two more times before showing this message, so the failure surfaces within three attempts. Before v2.1.208, Claude Code spent the full [retry budget](#automatic-retries) resending the request with the placeholder credential and then reported a generic `401` authentication error instead of the script failure.

Running `/login` doesn't help here: the helper's output [takes precedence](/docs/en/authentication#authentication-precedence) over a saved login for as long as the setting is present.

**What to do:**

* Run the command configured in `apiKeyHelper` directly in your shell to reproduce the failure
* If the command reports an expired session, re-authenticate with your credential provider, for example by signing in to your SSO or secrets vault again
* Fix the command so it prints only the key to stdout, as a single token of printable ASCII up to 16,384 characters, and exits with code 0. See [rotate credentials with apiKeyHelper](/docs/en/llm-gateway-connect#rotate-credentials-with-apikeyhelper) for a working setup.
* Run `/status` to see the failure and confirm `apiKeyHelper` is the active credential source. The `apiKeyHelper` row shows `Failing` with the last failure's detail, such as the exit code and the command's error output, and disappears after the next successful run. Before v2.1.274, `/status` showed only the credential source, not the failure.

### Claude Code didn't send your claude.ai login

These messages mean Claude Code refused your request and didn't send your claude.ai login:

```text theme={null}
Your organization's settings need an update. Ask your administrator to fix the API key helper configuration.
Couldn't load your organization's settings. Check your connection, then restart Claude Code.
Restart Claude Code to finish signing in.
```

**What to do:**

* `Your organization's settings need an update`: ask your administrator to fix the API key helper configuration
  * To tell your administrator which managed sources your machine has, run `/status` at the Claude Code prompt and copy the [`Setting sources` line](/docs/en/managed-settings#read-the-source-in-/status). If a `Skipped sources` or `Partly applied sources` line appears, copy it too
  * If you administer the settings and the helper is in a machine's managed settings file or MDM policy, see [When a machine's `apiKeyHelper` isn't in effect](/docs/en/server-managed-settings#machine-apikeyhelper-not-in-effect)
* `Couldn't load your organization's settings`: check your connection, then restart Claude Code. If the message comes back after a restart, tell your administrator
* `Restart Claude Code to finish signing in`: restart Claude Code

Before v2.1.315, a refused prompt or file upload printed one message that began `Claude Code didn't send your claude.ai login`.

### Invalid request header value

A value Claude Code was about to send as a request header contains a character that HTTP headers can't carry: a line break, a NUL byte, or a character above `U+00FF`, such as a curly quote or a zero-width space. Claude Code stops the request before anything is sent and names the variable or setting to fix. The usual cause is a credential pasted from a document or chat that carried an invisible character or a stray line break.

Claude Code runs this check when it sends requests to the Claude API directly or through an [LLM gateway](/docs/en/llm-gateway). On a third-party cloud provider such as [Amazon Bedrock](/docs/en/amazon-bedrock), Claude Code doesn't run it before sending.

```text theme={null}
Invalid auth token · Fix external auth token
Invalid ANTHROPIC_CUSTOM_HEADERS · Fix the environment variable
Invalid request header from the environment · Fix the environment variable
```

The first part of the message depends on where the bad value came from:

* `Invalid auth token`: a bearer token from [`ANTHROPIC_AUTH_TOKEN`](/docs/en/env-vars) or [`CLAUDE_CODE_OAUTH_TOKEN`](/docs/en/env-vars)
* `Invalid ANTHROPIC_CUSTOM_HEADERS`: a header name or value you set in [`ANTHROPIC_CUSTOM_HEADERS`](/docs/en/env-vars). The description counts which `Name: Value` pair is at fault, such as `distinct header 2 of 3 parsed from ANTHROPIC_CUSTOM_HEADERS`, without repeating the name or value, since you chose both.
* `Invalid request header from the environment`: a value Claude Code copies into a request header from another environment variable, such as `CLAUDE_AGENT_SDK_CLIENT_APP`. The description names the variable to fix.

Claude Code reports a bad `ANTHROPIC_API_KEY` caught by this check as [Invalid API key](#invalid-api-key), with the same trailing description. It reports a bad saved `/login` credential as [Not logged in](#not-logged-in) instead; run `/login` to save a fresh one. An [`apiKeyHelper`](/docs/en/settings-reference#apikeyhelper) script's output never reaches this check: Claude Code validates it when the script runs, and output an HTTP header can't carry fails with [Your apiKeyHelper script is failing](#your-apikeyhelper-script-is-failing).

After the second `·`, the message describes the problem, as in this full example:

```text theme={null}
Invalid auth token · Fix external auth token · Invalid Authorization header value from ANTHROPIC_AUTH_TOKEN: it contains a line break at character 41 (120 characters on 2 lines).
```

Positions count characters starting at one. The description is built from fixed phrases and character counts, so it never includes the value itself. It names the offending character only when it is a well-known invisible or typographic character, such as a byte-order mark, a zero-width space, or a curly quote, and reports anything else as `a non-ASCII character`.

**What to do:**

* Re-set the variable or setting the message names, retyping the characters around the reported position rather than pasting from the same source again
* For `ANTHROPIC_CUSTOM_HEADERS`, keep one `Name: Value` pair per line and rewrite the pair the message counts
* Run `/status` to confirm which credential source is active

### This organization has been disabled

The API rejected the request because the credential Claude Code sent belongs to a disabled organization.

```text theme={null}
Your ANTHROPIC_API_KEY belongs to a disabled organization · Unset the environment variable to use your subscription instead
Your ANTHROPIC_API_KEY belongs to a disabled organization · Update or unset the environment variable
API Error: 400 ... This organization has been disabled.
```

The credential to check depends on how the message starts:

* **`Your ANTHROPIC_API_KEY`**: check the `ANTHROPIC_API_KEY` variable for an old key, such as one from a previous employer or project
* **`API Error: 400`**: check your other credentials, such as your saved login or an [`apiKeyHelper`](/docs/en/settings-reference#apikeyhelper) key

If you export the `ANTHROPIC_API_KEY` environment variable in your shell profile or load it from `.env`, your requests can use that key in place of an active subscription. See [authentication precedence](/docs/en/authentication#authentication-precedence) for the resolution order.

**What to do:**

If the message includes `to use your subscription instead`, unset the variable in your shell and relaunch:

> [tab] macOS/Linux
>
> ```bash theme={null}
> unset ANTHROPIC_API_KEY
> claude
> ```

> [tab] Windows PowerShell
>
> ```powershell theme={null}
> Remove-Item Env:ANTHROPIC_API_KEY
> claude
> ```

Check `~/.zshrc`, `~/.bashrc`, or `~/.profile` for `export ANTHROPIC_API_KEY=...` lines and remove them to make the change permanent. On Windows, check your PowerShell profile at `$PROFILE` and your User environment variables for `ANTHROPIC_API_KEY`. Run `/status` inside Claude Code to confirm which authentication method is active.

These fixes apply when the message comes back after you unset the variable or appears in one of its other forms:

* **The same message appears again**: remove `ANTHROPIC_API_KEY` from any `.env` file you load and the `env` block in your [settings files](/docs/en/settings#where-settings-live)
* **The message says `Update or unset`**: Claude Code found no claude.ai login to fall back to. Unset the key in your shell and run `/login` in a session, or replace the key with one from an active Console organization. In [bare mode](/docs/en/headless#start-faster-with-bare-mode), replace the key.
* **The message starts with `API Error: 400`**: run `/status` in a session to see the credential in use, then replace it. For a saved login, sign in with a different account or contact support.

### Your organization has disabled API key authentication

This message requires Claude Code v2.1.169 or later. Your Console organization's admin has turned off API key authentication, so the API rejects the key Claude Code is sending. The recovery hint after the `·` varies by where the key came from:

```text theme={null}
Your organization has disabled API key authentication · Run /login to sign in with your claude.ai account
Your organization has disabled API key authentication · Unset ANTHROPIC_API_KEY to use your claude.ai account instead
Your organization has disabled API key authentication · Unset ANTHROPIC_API_KEY and run /login to sign in with your claude.ai account
Your organization has disabled API key authentication · Unset the apiKeyHelper setting and run /login to sign in with your claude.ai account
Your organization has disabled API key authentication · Sign in again with your claude.ai account
```

The last form appears in a session the Claude Desktop app runs, such as the Code tab or Cowork, where you sign in again from the app.

Environment variables and `apiKeyHelper` take precedence over `/login`, so running `/login` alone doesn't help while either is still supplying a key. See [Authentication precedence](/docs/en/authentication#authentication-precedence).

**What to do:**

* If the message names `ANTHROPIC_API_KEY`, unset it in the current shell and remove it from your shell profile or `.env` file, then relaunch `claude`
* If the message names `apiKeyHelper`, remove the [`apiKeyHelper`](/docs/en/settings-reference#apikeyhelper) setting from your `settings.json`
* Run `/login` to sign in with your claude.ai account
* Run `/status` afterward to confirm the active credential is your subscription rather than an API key
* If you need API key authentication for automation, ask your organization admin to re-enable it in the Console

### Your organization has disabled Claude subscription access

This message means the API isn't accepting subscription logins for your Claude organization:

```text theme={null}
Your organization has disabled Claude subscription access for Claude Code · Use an Anthropic API key instead, or ask your admin to enable access
```

You can't turn subscription access back on with local settings, environment variables, or CLI flags.

The Agent SDK and `-p` non-interactive mode surface this as the `oauth_org_not_allowed` error code.

**What to do:**

* Ask your admin to enable Claude Code access for your organization
* Authenticate with a Console API key instead of your subscription. See [Claude Console authentication](/docs/en/authentication#claude-console-authentication) for setup.
* If you are the admin and do not see an option to enable access, contact [Anthropic support](https://support.claude.com)

### Claude Code has been disabled for your organization

An admin archived your Console organization's [Claude Code workspace](https://platform.claude.com/docs/en/manage-claude/workspaces#claude-code-workspace), so Claude Code can't create an API key for your Console sign-in:

```text theme={null}
Claude Code has been disabled for your organization. Contact your organization administrator.
```

**What to do:**

1. Ask an admin to contact [Anthropic support](https://support.claude.com) to turn Claude Code back on.
2. After support turns it back on, sign in again with the [option that creates an API key](/docs/en/authentication#sign-in-without-an-api-key). The first sign-in that creates a key also creates a new Claude Code workspace, without the old spend limits and settings.
3. Have an admin set spend limits and other workspace settings again on the new Claude Code workspace.

### Scheduled tasks are off for your organization

[Cloud scheduled tasks](/docs/en/routines) are off for your organization, so you can't create or run them. The message from claude.ai calls them scheduled tasks or routines, and a sentence about your admin follows:

```text theme={null}
Scheduled tasks are off for your organization. …
Routines are off for your organization. …
```

You can't turn them on with local settings, environment variables, or CLI flags.

**What to do:**

* Ask your Team or Enterprise Owner whether they can turn on the toggle labeled **Scheduled tasks** at [**Organization settings > Capabilities > Remote sessions**](https://claude.ai/admin-settings/capabilities)

### Remote Control requires the Anthropic API

The session isn't talking to the Anthropic API directly, which [Remote Control](/docs/en/remote-control) requires.

```text theme={null}
Remote Control is only available when using Claude via api.anthropic.com. CLAUDE_CODE_USE_BEDROCK is set, so this session is using Amazon Bedrock — unset it (or run in a shell without it) to use Remote Control.
```

A second sentence explains what routed the session away from the Anthropic API; before v2.1.219, the message was the first sentence alone. Depending on the cause, the message names:

* A `CLAUDE_CODE_USE_*` provider variable, such as `CLAUDE_CODE_USE_BEDROCK` for [Amazon Bedrock](/docs/en/amazon-bedrock) or `CLAUDE_CODE_USE_VERTEX` for [Google Cloud's Agent Platform](/docs/en/google-vertex-ai)
* [`ANTHROPIC_BASE_URL`](/docs/en/env-vars) pointing at a host other than `api.anthropic.com`, such as an [LLM gateway](/docs/en/llm-gateway) or proxy, even when you sign in with claude.ai; before v2.1.196, a custom base URL didn't block Remote Control
* `ANTHROPIC_UNIX_SOCKET` set, so the session sends its requests through a local socket rather than to `api.anthropic.com`
* An enterprise [cloud gateway](/docs/en/claude-apps-gateway) sign-in made through `/login`, which doesn't support Remote Control and has no variable to unset

**What to do:**

* Unset the variable the message names, such as `CLAUDE_CODE_USE_BEDROCK` or `ANTHROPIC_BASE_URL`, and restart the session, or start Remote Control from a session that talks to the Anthropic API directly
* If the variable isn't set in your shell, check the `env` key in your [settings files](/docs/en/settings#where-settings-live), which applies environment variables to every session
* For this and the other Remote Control startup messages, see [Troubleshoot Remote Control](/docs/en/remote-control#troubleshooting)

### Remote Control couldn't refresh your login

Claude Code runs a live [Remote Control](/docs/en/remote-control) connection on short-lived credentials that it obtains and renews using your saved claude.ai login. When claude.ai stops accepting that login, or Claude Code has no saved login left, Claude Code stops Remote Control and needs you to sign in again. Either failure can happen while Claude Code is still connecting or later, when it renews the credentials.

When Claude Code asks the login service to refresh your saved login and gets no answer, it keeps Remote Control running and tries the refresh again while the connection's current credential is still valid. A refresh gets no answer when Claude Code can't reach the login service, the request times out, or the service fails without rejecting your login. If the login service still isn't answering when that credential expires, Claude Code stops Remote Control and reports `OAuth token refresh failed`.

When Claude Code stops Remote Control, it shows the reason in a warning and in a transcript line that starts with `Remote Control disconnected`. Your local session keeps running without Remote Control. This section covers these lines:

```text theme={null}
Remote Control disconnected — Claude.ai login expired — run /login to restore Remote Control
Remote Control disconnected — Claude.ai login expired — run /login, then /remote-control
Remote Control disconnected — Claude.ai login was rejected — run /login, then /remote-control
Remote Control disconnected — OAuth token unavailable — run /login to restore Remote Control
Remote Control disconnected — OAuth token refresh failed — run /login to re-authenticate
Remote Control disconnected — JWT refresh failed: no OAuth token — run /login
Remote Control disconnected — Signed out of Claude — run /login, then /remote-control
```

Claude Code names the cause in the middle of the message:

* `Claude.ai login expired` and `Claude.ai login was rejected`: claude.ai no longer accepts your saved login token, because it expired or was revoked
* `OAuth token unavailable`: Claude Code had no saved login token when the connection's credential came due for renewal
* `OAuth token refresh failed`: claude.ai rejected your saved login token while Claude Code was reconnecting, and refreshing the token produced no new one
* `JWT refresh failed: no OAuth token`: Claude Code found no saved login token to renew with
* `Signed out of Claude`: you signed out on this machine, for example by running `/logout` in another terminal, so Claude Code has no saved login left to renew the connection with

**What to do:**

* Run `/login` to sign in again
* Run `/remote-control` to reconnect the session. Messages ending `run /login to restore Remote Control` don't need this step: Claude Code reconnects on its own once you sign in.

Before v2.1.224, `OAuth token refresh failed — run /login to re-authenticate` read `OAuth token refresh failed — re-authenticate, then re-enable Remote Control`, and `JWT refresh failed: no OAuth token — run /login` read `no OAuth token available for recovery (code <N>)`. The `Claude.ai login expired`, `Claude.ai login was rejected`, and `OAuth token unavailable` messages were added in v2.1.225.

Before v2.1.238, Claude Code reported the cases that now say `Signed out of Claude` as `JWT refresh failed: no OAuth token — run /login`, and stopped Remote Control with `Claude.ai login expired — run /login to restore Remote Control` as soon as one login refresh got no answer.

### Remote Control could not renew this computer's connection

This warning appears in the terminal running [`claude remote-control`](/docs/en/remote-control#start-a-remote-control-session) when the server can't use your claude.ai login to renew its connection's credential before it expires. The warning's last sentence says how long the current credential still works, or that it has already expired:

```text theme={null}
Remote Control could not renew this computer's connection: claude.ai did not accept the sign-in it uses. Run `claude /login` to sign in again. The connection keeps working for about 26 hours; if it still cannot sign in then, it stops.
```

**What to do:**

* If the warning tells you to run `claude /login`, open another terminal on the machine running the server, run `claude /login` there, and sign in with your claude.ai account
* If the server still can't sign in once the connection's credential has expired, it prints an error containing `Poll: Authentication failed (401)` and stops. Sign in again as the warning's second sentence says, then run `claude remote-control` again in the terminal where the server stopped.

### Remote Control stopped because the signed-in account changed

Claude Code shows this line during a [Remote Control](/docs/en/remote-control) session when you sign in to a different claude.ai account or organization on this machine. You made the switch outside the Claude Code session, for example by running `/login` in another terminal.

```text theme={null}
Remote Control disconnected — signed-in claude.ai account or organization changed on this machine — run /remote-control to start a session for the current account, or /login to switch back, then /remote-control
```

Your local session keeps running without Remote Control.

**What to do:**

* In your terminal session, run `/remote-control` to start a new Remote Control session under the current account or organization
* If you then send a message and see the ["This session belongs to another account" dialog](/docs/en/sessions#session-owner-dialog), Remote Control turns off again. Answer the dialog in your terminal, then run `/remote-control` again.
* In VS Code, run `/remote-control` in a new conversation
* To switch back, run `/login` and sign in to the previous account or organization again. Then run `/remote-control`.

### Remote Control stopped because the app running the session signed out or switched accounts

When the Claude desktop app or an IDE hosts your session, Claude Code gets its login token from that app rather than from `/login`. When claude.ai rejects that token, Claude Code asks the app for a new one. If the app answers that it's signed out, or that it's now signed in to a different Claude account, Claude Code ends the [Remote Control](/docs/en/remote-control) session and sends the app one of these lines:

```text theme={null}
Remote Control stopped — the app running this session is now signed in to a different Claude account
Remote Control stopped — the app running this session is signed out of Claude. Sign in there, then turn Remote Control back on
```

Your local session keeps running without Remote Control.

**What to do:**

* If the app is signed out, sign in to it again, then turn Remote Control back on in the app
* If the app switched accounts, Claude Code can't continue the ended session under the new account. Start a new Remote Control session under that account.

Before v2.1.238, Claude Code sent the app the `run /login` messages listed under [Remote Control couldn't refresh your login](#remote-control-couldnt-refresh-your-login) in both cases.

### OAuth token revoked or expired

Your saved login is no longer valid.

When the saved login has already been cleared after a failed refresh, see [Login expired](#login-expired) instead. If you authenticate with a long-lived token in [`CLAUDE_CODE_OAUTH_TOKEN`](/docs/en/env-vars), you see the same messages when that token expires or is revoked.

```text theme={null}
OAuth token revoked · Please run /login
Please run /login · API Error: 401 OAuth access token has expired ...
```

In [non-interactive mode](/docs/en/headless) (`-p`) and the [Agent SDK](/docs/en/agent-sdk/overview), the messages read as follows, and the structured error code is `authentication_failed`:

```text theme={null}
Failed to authenticate: OAuth token revoked. Please log in again or contact your administrator.
Failed to authenticate: OAuth token revoked. Set CLAUDE_CODE_OAUTH_TOKEN to a new token from `claude setup-token`, or unset it and run `claude auth login`.
Failed to authenticate. API Error: 401 OAuth access token has expired ...
```

Before v2.1.287, in non-interactive mode and the Agent SDK, the revoked message read `Your account does not have access to Claude. Please login again or contact your administrator.`

**What to do:**

* Run `/login` at the Claude Code prompt to sign in again
* If your `-p` command or Agent SDK program uses a saved login, run `claude` in the same environment, complete `/login`, then run the command or program again. For automation that can't sign in interactively, authenticate with [`ANTHROPIC_API_KEY`](/docs/en/env-vars) or [generate a long-lived token with `claude setup-token`](/docs/en/authentication#generate-a-long-lived-token).
* If you authenticate with the `CLAUDE_CODE_OAUTH_TOKEN` environment variable, Claude Code keeps sending the value you set after a request fails with a 401, rather than switching to a stored login's token. [`/status`](/docs/en/commands) shows this credential as an `Auth token` row reading `CLAUDE_CODE_OAUTH_TOKEN`. Generate a fresh token with [`claude setup-token`](/docs/en/authentication#generate-a-long-lived-token) and restart with it, or unset the variable and run `/login`. Before v2.1.225, Claude Code could replace the variable's value mid-session with the short-lived access token from a stored login, and the session failed with 401 errors again once that token expired.
* For repeated prompts to log in across launches, see the system clock checks and macOS credential-storage recovery steps in [Troubleshooting](/docs/en/troubleshoot-install#not-logged-in-or-token-expired)
* For other failures including `403 Forbidden` and OAuth browser issues, see [Login and authentication](/docs/en/troubleshoot-install#login-and-authentication)

### API Error: 401 Invalid authentication credentials

The API recognized the format of your credential but rejected the account or organization behind it. Anthropic returns this message when a credential was recently revoked, when an organization was disabled or removed your access, or when the account itself was deactivated, so an expired token isn't the cause. The credential can be your saved login or an approved `ANTHROPIC_API_KEY`, and the fix differs, so start by running `/status` to see which one is active.

```text theme={null}
Please run /login · API Error: 401 Invalid authentication credentials
```

**What to do:**

* If `/status` shows an `API key` row that isn't marked as not in use, an approved [`ANTHROPIC_API_KEY`](/docs/en/authentication#authentication-precedence) is the active credential and takes precedence over your login, so `/login` doesn't replace it. Rotate the key in the Claude Console, or fall back to your subscription by running `unset ANTHROPIC_API_KEY`, or in PowerShell `Remove-Item Env:ANTHROPIC_API_KEY`.
* If `/status` shows only your login, run `/login` once. If the credential was revoked, a fresh login replaces it.
* If the same message returns for the same login account, the account or organization is no longer active. Check the account and organization that `/status` reports, and ask your organization admin to restore access.
* If [`ANTHROPIC_BASE_URL`](/docs/en/env-vars) points at an [LLM gateway](/docs/en/llm-gateway), the text after `401` is your gateway's message rather than Anthropic's, and `/login` doesn't change it. Fix the credential your gateway expects instead.
* If every request fails with a `401` once your gateway has the credential it expects, check that the gateway and its upstream accept [tool search](/docs/en/mcp#tool-search-through-a-gateway) fields. By default, Claude Code sends `defer_loading` tool fields and `tool_reference` blocks, with the `anthropic-beta` header that enables them. Before v2.1.304, tool search was off behind a gateway unless you turned it on with `ENABLE_TOOL_SEARCH`.

### Login expired

Claude Code tried to renew your saved claude.ai login and the OAuth service rejected the stored refresh token.

Unless [another saved credential takes over](/docs/en/authentication#after-the-login-expires), model requests then stop with this message:

```text theme={null}
Login expired · Please run /login
```

You might see `Login expired · Sign in again to continue` instead.

In [non-interactive mode](/docs/en/headless) (`-p`) and the [Agent SDK](/docs/en/agent-sdk/overview), the message starts as follows, and the structured error code is `authentication_failed`:

```text theme={null}
Failed to authenticate: OAuth session expired and could not be refreshed
```

If the login reached its time limit, the `/login` and non-interactive messages say `reached its time limit` instead on Claude Code v2.1.318 or later.

For a `Login expired` message that ends with `or re-authenticate your Anthropic profile`, see [Anthropic profile login expired](#anthropic-profile-login-expired).

When the renewal fails because the account itself is suspended, Claude Code shows [Your account is on hold](#your-account-is-on-hold) instead.

**What to do:**

* Run `/login` to sign in again. To use Claude Console billing instead, see [Switch to Console billing](/docs/en/authentication#switch-to-console-billing-after-your-login-expires).
* In non-interactive mode, run `claude` in the same environment, complete `/login`, then rerun your command. For automation that can't sign in interactively, authenticate with `ANTHROPIC_API_KEY` or [generate a long-lived token with `claude setup-token`](/docs/en/authentication#generate-a-long-lived-token).
* If signing in keeps failing, see [Login and authentication](/docs/en/troubleshoot-install#login-and-authentication)

### Could not refresh your login because another Claude Code process is refreshing it

This message doesn't mean your login was rejected. Your saved claude.ai login had expired and needed renewing. Another Claude Code process on the same machine held the shared refresh lock, or exited and left it behind, and the refresh made no progress while this session waited. Claude Code stops the request before sending it:

```text theme={null}
Could not refresh your login because another Claude Code process is refreshing it (or exited mid-refresh) · Try again in a minute; if it keeps happening, close other Claude Code windows or sign in again with /login
```

In [non-interactive mode](/docs/en/headless) (`-p`) and the [Agent SDK](/docs/en/agent-sdk/overview), the message reads as follows, and the structured error code is `server_error`:

```text theme={null}
Failed to refresh OAuth token: another Claude Code process is refreshing it or exited mid-refresh. This is usually transient; retry in a minute, and if it persists close other Claude Code processes or sign in again
```

**What to do:**

* Try again in a minute. If another process completes the refresh first, this session uses the renewed login.
* If the message keeps returning, close other Claude Code windows and processes, then retry.
* If it returns with no other Claude Code process running, run `/login`. Signing in again doesn't wait on the refresh lock.

### Could not refresh your login: the disk that holds the Claude Code config directory is full

Free space on the disk that holds the Claude Code config directory, then send your message again. Signing in wouldn't help while the disk is full, because a new login couldn't be saved. The config directory is `~/.claude` in your home directory unless you set [`CLAUDE_CONFIG_DIR`](/docs/en/env-vars).

```text wrap theme={null}
Could not refresh your login: the disk that holds the Claude Code config directory (~/.claude by default), or your disk quota on it, is full · Delete files you no longer need on that disk, then try again · Signing in again won't help
```

In [non-interactive mode](/docs/en/headless) (`-p`) and the [Agent SDK](/docs/en/agent-sdk/overview), the message reads:

```text wrap theme={null}
Failed to refresh OAuth token: the disk that holds the Claude Code config directory (~/.claude by default), or your disk quota on it, is full. Delete files you no longer need on that disk and retry; signing in again won't help
```

**What to do:**

* For a script, rerun its `claude -p` command
* If the disk already shows free space, running out of disk quota or of inodes produces the same message. Delete your own files on that disk. If the message returns, delete many small files rather than a few large ones, because each file takes one inode whatever its size.

### Couldn't save your login

You signed in with claude.ai, but Claude Code couldn't save the login to its credential store, so the login didn't complete. On macOS this can happen when the login keychain locks, for example on sleep or idle, after Claude Code has already read or saved credentials in it during the same session.

```text theme={null}
Couldn't save your login. If your Mac's keychain is locked, unlock it and log in again.
Couldn't save your login. Try logging in again.
Couldn't save your login. Some saved sign-ins can't be read from your Mac's keychain. Unlock it if it's locked, then try again. If it keeps failing, run /logout or claude auth logout, then log in again. Logging out also signs you out of MCP servers and plugins.
```

**What to do:**

* On macOS, unlock the login keychain, then run `/login` again
* On other platforms, run `/login` again
* If the login still doesn't save, see [Not logged in or token expired](/docs/en/troubleshoot-install#not-logged-in-or-token-expired) for the keychain unlock command and other credential-storage recovery steps

### Sign in again to take your previous account or API key off the config file

This warning after you sign in means any account you were signed in with before may still be stored in [`~/.claude.json`](/docs/en/claude-directory#ce-claude-json):

```text theme={null}
Sign in again to take your previous account or API key off the config file.
```

An API key may still be in `~/.claude.json` too if a Console login created one on Linux or Windows.

**What to do:**

* To sign in again, run `claude auth login` in your shell, or `claude auth login --console` for a Console account

### Your account or API key may still be in the config file

You ran `/logout` or `claude auth logout`, and Claude Code signed this process out but couldn't confirm that [`~/.claude.json`](/docs/en/claude-directory#ce-claude-json) no longer holds your account. Either the save didn't land, or the file couldn't be read back to check.

```text theme={null}
Your account or API key may still be in the config file. Run claude auth logout.
```

An API key may still be in `~/.claude.json` too if a Console login created one on Linux or Windows.

**What to do:**

* Run `claude auth logout` in your shell to try the save again

### Couldn't start the local listener that receives the browser sign-in

Each of these messages from `/login`, `claude auth login`, or `claude setup-token` means Claude Code couldn't open the port on `127.0.0.1` where your browser returns the sign-in result.

With the notice that begins `The browser can't return the sign-in to Claude Code automatically`, the sign-in continues without that port. No browser opens, and the notice appears above a URL where you sign in instead:

```text wrap theme={null}
The browser can't return the sign-in to Claude Code automatically. After you sign in, paste the code shown.
```

With the message that includes `Couldn't start the local listener`, the sign-in stopped. That happens, for example, when you pipe input into `claude auth login`:

```text theme={null}
Couldn't start the local listener that receives the browser sign-in. Try again.
```

**What to do:**

* **`The browser can't return the sign-in to Claude Code automatically`**: you don't need to fix anything first. Open the URL shown under the notice in a browser and sign in. The browser then shows a code: paste it into Claude Code at the `Paste code here >` prompt, and the sign-in continues from there.
* **`Couldn't start the local listener that receives the browser sign-in`**: run the same command again. If it stops the same way, sign in with a token or API key instead of the browser. Or, if you piped input into `claude auth login`, run it in a terminal so it can take a pasted code.
* **To sign in with a token or API key instead of the browser**: if you use a claude.ai subscription, run [`claude setup-token`](/docs/en/authentication#generate-a-long-lived-token) on a machine where sign-in works. Then set the token it prints as the [`CLAUDE_CODE_OAUTH_TOKEN`](/docs/en/env-vars) environment variable on this machine. Otherwise set the `ANTHROPIC_API_KEY` environment variable to a key from the [Claude Console](https://platform.claude.com/settings/keys). [Authentication precedence](/docs/en/authentication#authentication-precedence) explains how Claude Code chooses between credentials.
* **To get the automatic browser return back**: Claude Code must be able to listen on `127.0.0.1`. If it runs inside a sandbox, check that the sandbox's policy allows listening on local ports, then sign in again. If listening should work there and the notice still appears, run `/feedback` so the report includes your environment details.

Before v2.1.305, the sign-in stopped as soon as the port couldn't be opened and showed no URL to sign in at. The message read, for example, `Failed to start OAuth callback server: Failed to start server. Is port 0 in use?`. On those versions, update Claude Code and sign in again, or sign in with a token or API key instead of the browser.

### Claude login not accepted

You tried to start a [cloud session](/docs/en/claude-code-on-the-web), and the server refused to create it with a 401: it didn't accept the Claude login this machine sent, usually because the login expired or was revoked.

The first part of the line is the server's own reason when it gives one. Otherwise the line reads:

```text theme={null}
Claude login not accepted · Run /login, then try again
```

**What to do:**

* Run `/login`, complete the sign-in, then start the session again

### Artifacts need a claude.ai login

Claude Code refused an [artifact](/docs/en/artifacts) publish or read because the session has no claude.ai login it can use for artifacts.

One form of the message reads:

```text theme={null}
Artifacts need a claude.ai login. Run /login and select "Claude account with subscription", then retry — the "Anthropic Console account" option does not provide claude.ai credentials.
```

**What to do:**

* Run `/login` and select **Claude account with subscription**
* When the message names a credential that takes precedence, such as `ANTHROPIC_API_KEY`, an `apiKeyHelper` setting, or a Console key saved by a previous `/login`, remove it the way the message says, then run `/login`
* When the message says this remote session authenticates through the machine that launched it, sign in to claude.ai on that machine, then reconnect the session
* When the message says the credential is injected by the session's host environment, you can't change it in that session; start a session that is signed in to claude.ai
* See [Availability](/docs/en/artifacts#availability) for the other requirements artifacts have, such as plan, model provider, and organization policy

### Administrator policy requires a Cloud gateway sign-in

An administrator's [managed settings](/docs/en/managed-settings) on this machine set [`forceLoginMethod`](/docs/en/settings-reference#forceloginmethod) to `"gateway"` or set [`forceLoginGatewayUrl`](/docs/en/settings-reference#forcelogingatewayurl). Your session needs the [Claude apps gateway](/docs/en/claude-apps-gateway) sign-in unless you select a cloud provider through a variable such as `CLAUDE_CODE_USE_BEDROCK`.

You see one of two messages:

```text theme={null}
Not signed in to the Cloud gateway — run /login.
```

Model requests fail with this message when the session has no gateway sign-in, for example because you haven't run `/login` since the policy reached the machine.

If the machine also has an API credential and the managed settings set `forceLoginMethod` or `forceLoginOrgUUID`, Claude Code can exit at startup instead. That credential can be one of these:

* An `ANTHROPIC_API_KEY` or `ANTHROPIC_AUTH_TOKEN` variable
* An `apiKeyHelper` setting
* An API key saved by an earlier Claude Console login

The startup message names the credential the session is configured with, where it's set, and the step that removes it. For example, with an `ANTHROPIC_API_KEY` variable set in your shell, it reads:

```text theme={null}
Administrator policy requires a Cloud gateway sign-in on this machine, but this session is configured with an API key from ANTHROPIC_API_KEY, which a gateway machine does not accept.

To continue: unset ANTHROPIC_API_KEY (or run in a shell without it), then run claude and sign in with /login.
```

**What to do:**

* For `Not signed in to the Cloud gateway`, run `/login` and complete the sign-in on the **Cloud gateway** screen
* For the startup message, remove the credential by following the steps at the end of the message
* If you believe the machine shouldn't require the gateway, ask the administrator who manages it to remove `forceLoginMethod` and `forceLoginGatewayUrl` from its managed settings

On v2.1.261 through v2.1.283, the startup message listed the possible credentials instead of naming the configured one. It began `Administrator policy requires a Cloud gateway sign-in on this machine; the Anthropic-issued credential configured here (ANTHROPIC_API_KEY, ANTHROPIC_AUTH_TOKEN, or apiKeyHelper) is not used.` If you see that wording and can't tell which credential to remove, update to v2.1.284 or later and start `claude` again.

On v2.1.265, a regression also showed the first message in some LLM-gateway and proxy configurations that authenticate with an API key, `apiKeyHelper`, or custom headers, even with no administrator requirement on the machine. Update to v2.1.266 or later. You don't need to change your configuration.

### Your account is on hold

The Claude account behind your login has been suspended. Claude Code shows the first message when it tries to renew your saved login and learns of the hold, and the second when a sign-in you complete in the browser reports it:

```text theme={null}
Your account is on hold and can't use Claude Code. View details or appeal: https://claude.ai/restricted
Your account is on hold and can't sign in to Claude Code. View details or appeal: https://claude.ai/restricted
```

Signing in again with the same account doesn't clear the message, because the hold is on the account rather than the login. In [non-interactive mode](/docs/en/headless) (`-p`) and the [Agent SDK](/docs/en/agent-sdk/overview), the structured error code is `account_on_hold`. Before v2.1.235, Claude Code reported a held account as [Login expired · Please run /login](#login-expired), whose recovery steps can't clear a hold.

**What to do:**

* Open the link in the message to view the hold's details or appeal it
* If you have another Claude account or an API key that isn't affected by the hold, you can keep working while the hold is resolved: run `/login` with that account, or set the key with `ANTHROPIC_API_KEY`

### Anthropic profile login expired

Claude Code is authenticating through an Anthropic credential profile whose saved login credential has expired, and the profile holds no refresh credential Claude Code can use to renew it. Claude Code stops each request locally without retrying.

```text theme={null}
Anthropic profile login expired · Re-authenticate your Anthropic profile
Login expired · Run /login to sign in again, or re-authenticate your Anthropic profile
```

**What to do:**

* If the message leads with `Login expired`, run `/login` to sign in again
* To renew a profile that the keyless Console sign-in or the Claude Platform CLI's `ant auth login` wrote, run `/login` on a machine that [offers the keyless sign-in](/docs/en/authentication#sign-in-without-an-api-key). Choose the Anthropic Console account, then **Sign in with your Console account**. Claude Code replaces the expired credential in that profile
* If your organization turned off sign-ins without an API key, [switch to an API key](/docs/en/authentication#turn-off-sign-ins-without-an-api-key) instead
* To renew a profile that another tool created, sign in again with that tool. If you choose **Sign in with your Console account** at `/login` instead, Claude Code leaves the profile as it is and creates an API key
* If an administrator provisioned the profile's credential, ask them to issue a new one
* Run `/status` to confirm the active credential source and profile name
* To stop using the profile, unset `ANTHROPIC_PROFILE` if you set it, then authenticate another way, such as `/login` or `ANTHROPIC_API_KEY`

How the message starts tells you how Claude Code found the profile:

* When Claude Code discovered the profile from your configuration directory and its auth mode is `user_oauth`, the message leads with `Login expired` and offers `/login` first. Claude Code gives a working `/login` precedence over the discovered profile and then authenticates with your claude.ai account instead. From v2.1.234 until v2.1.277, this form read `Anthropic profile login expired · Run /login to use your claude.ai account instead, or re-authenticate the profile`. Before v2.1.234, Claude Code showed the `Re-authenticate your Anthropic profile` form in this case too.
* When you selected the profile with `ANTHROPIC_PROFILE`, the message leads with `Anthropic profile login expired`.

This appears only when the active credential comes from an Anthropic credential profile, one you select with the `ANTHROPIC_PROFILE` environment variable, that Claude Code discovers as the active profile in your Anthropic configuration directory, or that Claude Code wrote when you [signed in without an API key](/docs/en/authentication#sign-in-without-an-api-key). Sessions that authenticate with an API key, a bearer token such as `ANTHROPIC_AUTH_TOKEN`, or a third-party provider never see this message.

### OAuth scope requirement

The stored token predates a permission scope that a newer feature needs:

```text theme={null}
OAuth token does not meet scope requirement: user:profile
```

**What to do:**

* Run `/login` to get a new token with the current scopes. You don't need to log out first.

### claude.ai rejected the session token

A [claude.ai connector](/docs/en/mcp#use-mcp-servers-from-claude-ai) request failed because claude.ai rejected the token from your Claude Code login. The rejected token is your login, not the connector's own authorization in claude.ai, so authorizing the connector again doesn't resolve it. In `/mcp`, the connector shows as `session token rejected` and its detail view reads:

```text theme={null}
claude.ai rejected the session token. Run /login, then reconnect.
```

**What to do:**

* Run `/login` to sign in again
* Reconnect the connector from `/mcp`, or run `/mcp reconnect <server>`. Reconnecting before you sign in again leaves the connector in the same state. The `/mcp` panel's **Reconnect** option reports `your claude.ai session token was rejected`; the typed `/mcp reconnect <server>` form reports a successful reconnect even though the token is still rejected.

Before v2.1.222, Claude Code marked the connector as needing authentication instead, which pointed you at the connector's authorization flow even though completing it didn't resolve the state.

### MCP server needs you to sign in again

A remote [MCP server](/docs/en/mcp) rejected the credential on a tool call mid-session, for example because a sign-in or token expired or because the token lacks a permission the tool needs.

For a server you sign in to from Claude Code, including a claude.ai connector, the message reads:

```text theme={null}
MCP server "<name>" needs you to sign in again (run /mcp to re-authenticate)
```

Run `/mcp`, select the server, and sign in again from its menu.

For a server configured with a [`headersHelper`](/docs/en/mcp#use-dynamic-headers-for-custom-authentication) script, Claude Code has already re-run the helper and retried the call once before showing this:

```text theme={null}
MCP server "<name>" rejected the credential from its headersHelper (check the helper and run /mcp to reconnect, or to authenticate if the server also uses OAuth)
```

Check that the helper returns a credential the server accepts, then reconnect from `/mcp`, which runs the helper again.

For a server with a static `Authorization` header in its configuration:

```text theme={null}
MCP server "<name>" rejected the Authorization header in its config (update it, then run /mcp to reconnect)
```

Update the header value where the server is configured, then reconnect from `/mcp`.

In a [Cowork](https://claude.com/docs/cowork/overview) session on your machine in the Claude Desktop app, these messages mean the MCP server rejected a credential it was given. Fix the one the message names, then start a new task or chat in Cowork:

```text theme={null}
MCP server "<name>" rejected the credential from its headersHelper (check the helper, then start a new task or chat)
MCP server "<name>" rejected the Authorization header in its config (update it, then start a new task or chat)
```

* **`headersHelper` credential rejected**: check that the helper returns a credential the server accepts, then start a new task or chat in Cowork
* **`Authorization` header rejected**: update the `Authorization` value under `headers` in that server's configuration, then start a new task or chat in Cowork

Before v2.1.302, a Cowork session showed the `run /mcp to reconnect` endings instead, although `/mcp` isn't available there. If you see such an ending in Cowork, still check the helper or update the header, then start a new task or chat. Before v2.1.273, the expired sign-in, `headersHelper`, and `Authorization` header cases all showed `MCP server "<name>" requires re-authorization (token expired)`.

A server can also refuse a tool call with HTTP 403 `insufficient_scope` to ask you to authorize a scope, sometimes one your token already lists. The message names that scope:

```text theme={null}
MCP server "<name>" needs additional permissions (scope: "<scope>") — run /mcp to re-authenticate
```

Run `/mcp`, select the server, and authenticate again from its menu.

When you set [`oauth.scopes`](/docs/en/mcp#restrict-oauth-scopes) or [`authServerMetadataUrl`](/docs/en/mcp#override-oauth-metadata-discovery) for the server, Claude Code requests that setting's scopes. Otherwise, it requests the scope the server named. To add a missing scope to `oauth.scopes`, follow [Add a scope the server asks for](/docs/en/mcp#add-a-scope-the-server-asks-for).

Before v2.1.274, this case showed the `needs you to sign in again` message, and before v2.1.273 it showed `requires re-authorization (token expired)` like the other cases.

### Couldn't read the stored credentials for MCP server

Claude Code keeps your sign-ins for OAuth [MCP servers](/docs/en/mcp) in a credential store. This message means Claude Code couldn't read that store, so a request to the server didn't run:

```text theme={null}
Couldn't read the stored credentials for MCP server "<name>", so the request didn't run. If your Mac's keychain is locked, unlock it, then try again.
Couldn't read the stored credentials for MCP server "<name>", so the request didn't run. Try again.
```

Your stored sign-ins are unchanged: try again once the store can be read, and sign in again only if the server then asks you to.

In a [`claude -p`](/docs/en/headless) or [Agent SDK](/docs/en/agent-sdk/overview) run on macOS, the keychain can become readable after a request has already gone out without the stored sign-in. That request fails with:

```text theme={null}
A request to MCP server "<name>" was sent without your stored credentials, so the server rejected it. The credentials are available now. Try again.
```

**What to do:**

* If the message asks you to unlock your Mac's keychain, run [`claude doctor`](/docs/en/cli-reference#cli-commands) in the shell session you run Claude Code from, and check its report for a keychain warning:
  * If a `macOS Keychain is not writable` warning suggests `security unlock-keychain`, or your shell has no `claude` command, run this unlock command in that shell session:

    ```bash theme={null}
    security unlock-keychain ~/Library/Keychains/login.keychain-db
    ```

  * If the warning says `Unlocking the Keychain won't help`, skip the unlock command and follow the fix in the warning

  * If the report lists no keychain warning, skip the unlock command

* Try again where you saw the message:
  * For `claude -p`, run the command again
  * In an interactive session, reconnect the server from `/mcp` if it shows as failed there, then ask Claude to try again
  * In an Agent SDK application that keeps running, call [`reconnectMcpServer()`](/docs/en/agent-sdk/typescript#methods) in TypeScript or [`ClaudeSDKClient.reconnect_mcp_server()`](/docs/en/agent-sdk/python#methods) in Python, or start a new session

* If the server then reports that it needs authentication, Claude Code found no sign-in it can use for that server. Sign in interactively: run `/mcp` in a Claude Code session, or [`claude mcp login <name>`](/docs/en/mcp#authenticate-from-the-command-line) in your shell. In an Agent SDK application, see [OAuth2 authentication in the Agent SDK](/docs/en/agent-sdk/mcp#oauth2-authentication).

Before v2.1.307, a `claude -p` or Agent SDK run on a Mac with a locked login keychain reported the server as needing authentication instead of showing either message.

### MCP server URL is missing or not a valid URL

Claude Code refused to start an OAuth sign-in for a remote MCP server because the server's configured `url` doesn't parse as a URL. Unless Claude Code has a more specific configuration problem to report for the server, running [`claude mcp login <name>`](/docs/en/mcp#authenticate-from-the-command-line) in your shell prints the refusal as:

```text theme={null}
Couldn't complete authentication for "<name>": This server's URL is missing or not a valid URL, so sign-in can't start. Fix the URL in its MCP config (or set the environment variable it uses) and try again.
```

**What to do:**

* Set the entry's `url` to the server's real endpoint where the server is configured, or set the environment variable that its [`${VAR}` reference](/docs/en/mcp#environment-variable-expansion-in-mcp-json) names, then run the sign-in again.

### Issuer mismatch in authorization response

During an [MCP OAuth sign-in](/docs/en/mcp#authenticate-with-remote-mcp-servers), the authorization server redirected back to Claude Code with an `iss` parameter that doesn't name the issuer that Claude Code expected from the server's OAuth metadata. A wrong issuer at this step is how an authorization server mix-up attack looks, so Claude Code fails the sign-in instead of exchanging the authorization code. Claude Code shows the error in the `/mcp` server menu after the browser sign-in:

```text theme={null}
Issuer mismatch in authorization response (RFC 9207): expected "https://auth.example.com", received "https://other.example.com"
```

`expected` is the issuer from the server's OAuth metadata, and `received` is the `iss` value the redirect carried. A sign-in whose redirect carries no `iss` parameter passes the check, unless the server's metadata sets `authorization_response_iss_parameter_supported`, in which case Claude Code fails the sign-in.

**What to do:**

* Try the sign-in again from `/mcp`
* If the error repeats, report it to the server operator. The fix is server-side: the authorization server must return the same issuer in the `iss` parameter that it advertises in its metadata
* To connect while the server is being fixed, start Claude Code with [`MCP_SDK_GENERATION=v1`](/docs/en/env-vars), which [turns this check off](/docs/en/mcp#compatibility-mode), and sign in again. You then lose a protection against mix-up attacks for every server, and token requests can go over plain HTTP, so prefer the server-side fix

### Stopped an OAuth request

This message means that Claude Code stopped an [OAuth request for an MCP server](/docs/en/mcp#authenticate-with-remote-mcp-servers) because an OAuth endpoint redirected it. In both forms of the message, the first address is the one that sent the redirect:

```text theme={null}
Stopped an OAuth request, which can hold secrets: https://auth.example.com redirected it to https://other.example.com. Ask the owner of https://auth.example.com to remove that redirect.
Stopped an OAuth request: https://auth.example.com redirected it more than 5 times. Ask the owner of https://auth.example.com to fix those redirects.
```

**What to do:**

* Ask whoever runs the first address, such as the MCP server's operator, to remove or fix the redirect. Then try again from `/mcp`.

### Refusing to send credentials to non-https token endpoint

On the [v2 runtime](/docs/en/mcp#mcp-client-runtimes), Claude Code by default sends an [MCP OAuth](/docs/en/mcp#authenticate-with-remote-mcp-servers) token request only to a token endpoint served over HTTPS or at these addresses:

* `localhost`
* `*.localhost`
* `127.0.0.1`
* `::1`

This message means the server's token endpoint uses `http://` at another address, so Claude Code stopped before sending the request. That happens after the browser sign-in, so the browser step succeeds first, and again whenever Claude Code refreshes the server's token.

At sign-in, `claude mcp login <name>` prints the message after `Couldn't complete authentication for "<name>":`, and `/mcp` shows it under the server's menu:

```text theme={null}
Refusing to send credentials to non-https token endpoint 'http://192.168.1.50:8123/oauth/token'. OAuth token requests MUST use TLS (localhost / *.localhost / 127.0.0.1 / ::1 are exempt).
```

Claude Code treats a server URL that has a query string or a long random-looking path segment as possibly secret. For such a server, it redacts the sign-in errors the MCP SDK raises before it shows or logs them. This error then shows `from the MCP SDK for` and the redacted server URL.

Other errors from the MCP SDK take the same shape for such a server. The redacted message can be this error only when the server's token endpoint uses `http://` at an address other than `localhost`, `*.localhost`, `127.0.0.1`, or `::1`.

**What to do:**

* Serve that token endpoint over HTTPS, for example by putting the server behind a reverse proxy or tunnel that terminates TLS and configuring the server to advertise the `https://` address
* To connect without changing the server, start Claude Code with [`MCP_SDK_GENERATION=v1`](/docs/en/env-vars), so that the token request [can go over plain HTTP](/docs/en/mcp#compatibility-mode), and sign in again. Credentials can then cross the network unencrypted, and a sign-in to any of your servers can continue past the [issuer check](#issuer-mismatch-in-authorization-response), so prefer serving the endpoint over HTTPS

Before v2.1.348, Claude Code also refused an `http://` token endpoint at `*.localhost`.

### AWS credentials expired or invalid

Your AWS session token expired or was rejected. This message appears on a 401 from [Claude Platform on AWS](/docs/en/claude-platform-on-aws) or the [Mantle endpoint](/docs/en/amazon-bedrock#use-the-mantle-endpoint), which is how those providers report an expired security token.

The action hint in the middle varies with your setup. The stable part is the leading `AWS credentials expired or invalid`:

```text theme={null}
AWS credentials expired or invalid · run /login and select "Claude Platform on AWS · refresh credentials", or run `aws sso login --profile myprofile` in another terminal · API Error: 401 ...
```

Before v2.1.273, this message appeared only when `awsAuthRefresh` was configured.

**What to do:**

* If the hint says credentials are managed by this environment, the app that launched Claude Code owns the credential and the other steps here don't apply: retry, or contact your administrator
* If [`awsAuthRefresh`](/docs/en/amazon-bedrock#advanced-credential-configuration) is set, run the command named in the message, such as `aws sso login --profile myprofile`, in another terminal and complete the browser sign-in, then retry. Otherwise refresh the AWS credential you use yourself: your SSO sign-in, access keys, API key, or proxy token
* With `awsAuthRefresh` set in an interactive session, you can instead run `/login`, choose **3rd-party platform**, then select **Claude Platform on AWS · refresh credentials** under **Using 3rd-party platforms** to run the same command without restarting Claude Code. See [Configure AWS credentials](/docs/en/claude-platform-on-aws#1-configure-aws-credentials)
* If the error repeats after the refresh command succeeds, confirm the identity is valid outside Claude Code with `aws sts get-caller-identity` in the same shell and profile

### AWS authentication failed

Your AWS provider returned a 403, or [Amazon Bedrock](/docs/en/amazon-bedrock) returned a 401.

Amazon Bedrock reports an expired security token as a 403, but a 403 is also how it reports an authorization denial, such as an `AccessDeniedException` from a missing IAM permission. Claude Code can't tell those two causes apart.

A 401 from Amazon Bedrock also lands here rather than under [AWS credentials expired or invalid](#aws-credentials-expired-or-invalid), because Amazon Bedrock doesn't report an expired token as a 401. A 401 from that endpoint typically comes from something else in the request path, such as a corporate proxy.

A credential refresh fixes an expired token and can't fix the other causes, so the message offers both:

```text theme={null}
AWS authentication failed · run /login and select "Claude Platform on AWS · refresh credentials", or run `aws sso login --profile myprofile` in another terminal · if credentials are current, check AWS permissions and model access · API Error: 403 ...
```

The action hint in the middle varies with your setup. The stable part is the leading `AWS authentication failed`.

When the 403 is Amazon Bedrock's answer that you don't have access to the model with the specified model ID, the hint instead tells you to enable the model for your account and region in the Amazon Bedrock console.

Before v2.1.273, this message appeared only when `awsAuthRefresh` was configured.

**What to do:**

* If the hint says credentials are managed by this environment, the app that launched Claude Code owns the credential and the other steps here don't apply: retry, or contact your administrator
* Refresh your AWS credentials in case an expired credential is the cause: run the [`awsAuthRefresh`](/docs/en/amazon-bedrock#advanced-credential-configuration) command named in the message when one is set, or refresh your SSO sign-in, access keys, API key, or proxy token yourself
* If your credentials are current, confirm the IAM permissions in [IAM configuration](/docs/en/amazon-bedrock#iam-configuration) are attached to the identity you're using and that the selected model is enabled for your account and region
* Run `aws sts get-caller-identity` to confirm which identity your requests use

### Google Cloud credentials expired or invalid

Your Google Cloud credentials for [Google Cloud's Agent Platform](/docs/en/google-vertex-ai) expired or were rejected: the request returned a 401, which is how Agent Platform reports credential expiry.

The action hint in the middle varies with your setup. The stable part is the leading `Google Cloud credentials expired or invalid`:

```text theme={null}
Google Cloud credentials expired or invalid · refresh your Google Cloud credentials (application default sign-in, or the key file in GOOGLE_APPLICATION_CREDENTIALS) and retry · API Error: 401 ...
```

**What to do:**

* If the hint says credentials are managed by this environment, the app that launched Claude Code owns the credential and the other steps here don't apply: retry, or contact your administrator
* If you set `CLAUDE_CODE_USE_ANTHROPIC_GOOGLE_CLOUD`, follow the steps for [Claude Models on Google Cloud (Anthropic managed)](/docs/en/claude-models-on-google-cloud-anthropic-managed#google-cloud-credentials-expired-or-invalid) instead
* If you authenticate with application default credentials, run the [`gcpAuthRefresh`](/docs/en/google-vertex-ai#advanced-credential-configuration) command named in the message, or `gcloud auth application-default login`, and complete the sign-in, then retry
* If you route through an [LLM gateway](/docs/en/llm-gateway) with `CLAUDE_CODE_SKIP_VERTEX_AUTH` set, refresh the gateway token in `ANTHROPIC_AUTH_TOKEN` or `ANTHROPIC_CUSTOM_HEADERS`, then retry
* If you authenticate with a service account key file, confirm `GOOGLE_APPLICATION_CREDENTIALS` points at a valid key. See [Configure GCP credentials](/docs/en/google-vertex-ai#3-configure-gcp-credentials)
* If the error repeats after a refresh, confirm the identity works outside Claude Code with `gcloud auth application-default print-access-token` in the same shell

Before v2.1.273, a 401 from Agent Platform showed the generic `Please run /login` or `Failed to authenticate` message instead, which can't refresh Google Cloud credentials.

### Google Cloud authentication failed

[Google Cloud's Agent Platform](/docs/en/google-vertex-ai) returned a 403, which it uses for authorization denials rather than expired credentials. Usually the identity you authenticate with is missing an IAM permission, or the model isn't enabled for your project.

The action hint in the middle varies with your setup. The stable part is the leading `Google Cloud authentication failed`:

```text theme={null}
Google Cloud authentication failed · refresh your Google Cloud credentials (application default sign-in, or the key file in GOOGLE_APPLICATION_CREDENTIALS) and retry · if credentials are current, check GCP IAM permissions and Vertex AI model access · API Error: 403 ...
```

**What to do:**

* If the hint says credentials are managed by this environment, the app that launched Claude Code owns the credential and the other steps here don't apply: retry, or contact your administrator
* If you set `CLAUDE_CODE_USE_ANTHROPIC_GOOGLE_CLOUD`, follow the steps for [Claude Models on Google Cloud (Anthropic managed)](/docs/en/claude-models-on-google-cloud-anthropic-managed#google-cloud-authentication-failed) instead
* Confirm the roles in [IAM configuration](/docs/en/google-vertex-ai#iam-configuration) are granted to the identity you authenticate with
* Confirm the model is enabled for your project. See [Request model access](/docs/en/google-vertex-ai#2-request-model-access)

Before v2.1.273, a 403 from Agent Platform showed the generic `Please run /login` or `Failed to authenticate` message instead, which can't refresh Google Cloud credentials.

### Microsoft Foundry authentication failed

[Microsoft Foundry](/docs/en/microsoft-foundry) returned a 401 or 403: the Azure credential on the request was rejected, or the identity behind it doesn't have access to the Foundry resource. The action hint in the middle varies with your setup.

The stable part is the leading `Microsoft Foundry authentication failed`:

```text theme={null}
Microsoft Foundry authentication failed · refresh your Foundry credential (ANTHROPIC_FOUNDRY_AUTH_TOKEN, ANTHROPIC_FOUNDRY_API_KEY, Azure sign-in for Entra, or your proxy token) and retry · if credentials are current, check access to the Foundry resource · API Error: 401 ...
```

**What to do:**

* If the hint says credentials are managed by this environment, the app that launched Claude Code owns the credential and the other steps here don't apply: retry, or contact your administrator
* Refresh the credential you configured in [Configure Azure credentials](/docs/en/microsoft-foundry#2-configure-azure-credentials): rotate `ANTHROPIC_FOUNDRY_API_KEY`, mint a fresh `ANTHROPIC_FOUNDRY_AUTH_TOKEN`, or run `az login` so the default Microsoft Entra credential chain can sign in again
* If the credential is current, confirm the identity has access to the Foundry resource. See [Azure RBAC configuration](/docs/en/microsoft-foundry#azure-rbac-configuration)

Before v2.1.273, a 401 or 403 from Microsoft Foundry showed the generic `Please run /login` or `Failed to authenticate` message instead, which can't refresh Azure credentials.

### Could not load AWS or Google Cloud credentials

Claude Code couldn't obtain usable credentials from the AWS credential provider chain or from your Google application default credentials on the machine it runs on, so no request reached your cloud provider. The detail after the `·` names the specific cause, such as an expired SSO session, missing application default credentials reported as `Could not load the default credentials`, or a revoked sign-in reported as `invalid_grant`:

```text theme={null}
API Error: Could not load AWS credentials · Could not load credentials from any providers. Check or refresh your AWS credentials and try again.
API Error: Could not load Google Cloud credentials · invalid_grant. Check or refresh your Google Cloud credentials and try again.
```

In [non-interactive mode](/docs/en/headless) with `-p` and in the [Agent SDK](/docs/en/agent-sdk/overview), the structured error code is `cloud_credential_error`. Before v2.1.267, the message showed only the detail text after `API Error:`, and the structured code was `server_error` or `unknown`.

**What to do:**

* Run your provider's sign-in command, such as `aws sso login --profile myprofile` or `gcloud auth application-default login`, then retry. [Bedrock, Agent Platform, or Foundry credentials not loading](/docs/en/troubleshoot-install#bedrock-agent-platform-or-foundry-credentials-not-loading) shows how to confirm the credentials outside Claude Code
* If the detail reads `AWS default-chain credential resolve timed out`, the chain hung rather than failed, so follow [AWS default-chain credential resolve timed out](#aws-default-chain-credential-resolve-timed-out) instead

### AWS default-chain credential resolve timed out

The AWS default credential provider chain didn't produce credentials within 60 seconds, so Claude Code stopped the resolve and failed the request. This timeout is one cause of [Could not load AWS or Google Cloud credentials](#could-not-load-aws-or-google-cloud-credentials). The failure is local credential resolution: the request never reached [Amazon Bedrock](/docs/en/amazon-bedrock), [Claude Platform on AWS](/docs/en/claude-platform-on-aws), or the [Mantle endpoint](/docs/en/amazon-bedrock#use-the-mantle-endpoint). Claude Code clears its [credential cache](/docs/en/amazon-bedrock#credential-caching-and-resolution-timeout) and retries before this error surfaces, so by the time you see it the chain has stalled on repeated attempts.

```text theme={null}
API Error: Could not load AWS credentials · AWS default-chain credential resolve timed out. Check or refresh your AWS credentials and try again.
```

Common causes are a `credential_process` command in your AWS profile that waits for input it can't receive, and a container or VM whose instance metadata service (IMDS) never answers the chain's probe.

Before v2.1.267, the message read `API Error: AWS default-chain credential resolve timed out`.
Before v2.1.207, a stalled chain left the request waiting indefinitely instead of failing.

**What to do:**

* Run `aws sts get-caller-identity` in the same shell with the same `AWS_PROFILE`. If it also hangs, fix the profile; a `credential_process` command that prompts interactively is a common cause.
* Complete the sign-in step before starting Claude Code, for example `aws sso login --profile myprofile`
* If your chain runs an interactive sign-in that legitimately needs more than 60 seconds, such as SSO with MFA through a wrapper like `aws-vault`, raise the limit in milliseconds with [`CLAUDE_CODE_AWS_CHAIN_RESOLVE_TIMEOUT_MS`](/docs/en/env-vars)

### Bedrock setup verification timed out waiting for AWS

A call to AWS during the [Bedrock setup wizard](/docs/en/amazon-bedrock#sign-in-with-bedrock)'s credential verification, such as the credential lookup or the identity check, didn't finish within the 60-second limit. The wizard stops waiting and fails the verification step:

```text theme={null}
Timed out after 60s waiting for AWS. Check your network and proxy settings; if a credential helper needs longer to prompt you, raise CLAUDE_CODE_AWS_CHAIN_RESOLVE_TIMEOUT_MS.
```

The number reflects your limit: 60 seconds by default, or the value you set in [`CLAUDE_CODE_AWS_CHAIN_RESOLVE_TIMEOUT_MS`](/docs/en/env-vars).

Common causes are a network or proxy that stalls requests to AWS, including the SSO token refresh, and a credential helper still waiting for input you can't see. Raise the limit only when the helper legitimately needs more time.

A single stalled request to AWS can also fail on its own per-request timeout, which shows a shorter message on the same step:

```text theme={null}
A request to AWS timed out. Check your network and proxy settings, then try again.
```

When the same timeouts occur on the model pin step, the wizard marks a model as `unreachable` instead of showing either message.

**What to do:**

* Run `aws sts get-caller-identity` in the same shell. If it also hangs, the stall is outside Claude Code, in your network, your proxy, or the credential helper in your AWS profile; fix that first.
* Complete any interactive sign-in before opening the wizard, for example `aws sso login --profile myprofile`
* If a credential helper in your AWS profile legitimately needs longer than 60 seconds to prompt you, raise the limit in milliseconds with [`CLAUDE_CODE_AWS_CHAIN_RESOLVE_TIMEOUT_MS`](/docs/en/env-vars)

### Cloud gateway session expired

You signed in through a [Claude apps gateway](/docs/en/claude-apps-gateway), and the gateway session saved on this machine has expired and couldn't be renewed, or the gateway no longer accepts it, for example after the gateway's [JWT secret is replaced](/docs/en/claude-apps-gateway-deploy#jwt-secret-rotation). If you see this line when you start `claude` interactively, the session has opened signed out of the gateway:

```text theme={null}
Cloud gateway session expired — run /login to reconnect.
```

The same line can appear mid-session when the gateway credential expires and Claude Code can't renew it.

In a [non-interactive](/docs/en/headless) run, a background or other unattended session, or a `claude` subcommand other than `claude auth`, Claude Code exits with this message instead when the gateway no longer accepts the session:

```text theme={null}
Cloud gateway <url> no longer accepts this session. Start `claude` and sign in again with /login.
```

**What to do:**

* Run `/login` in the session and complete the browser sign-in
* For a non-interactive launch, start `claude` in the same environment, run `/login`, then rerun your command

### Sign-in timed out while waiting for you to continue

During a [Claude apps gateway](/docs/en/claude-apps-gateway) sign-in, the gateway named the account that signed in, and Claude Code asked you to confirm it before saving the credential. You left the confirmation open past the sign-in's own expiry, and the gateway issued no refresh token that could renew it, so Claude Code stored nothing when you continued:

```text theme={null}
Sign-in timed out while waiting for you to continue. Try again.
```

**What to do:**

* Run `/login` again and confirm the account before the sign-in expires

### Gateway refused the request

You're signed in through a [Claude apps gateway](/docs/en/claude-apps-gateway), and a request returned a 403: the gateway, or the upstream behind it, refused it. Signing in again doesn't change a refusal, so the message points at your gateway administrator:

```text theme={null}
Gateway refused the request · signing in again won't change this — check with your gateway administrator · API Error: 403 ...
```

**What to do:**

* Ask your gateway administrator to look up the request. The `API Error:` tail carries the refusal the gateway returned
* For administrators: an [access control rule](/docs/en/claude-apps-gateway-config#http-tuning) on the gateway returns a 403 that the [audit log](/docs/en/claude-apps-gateway-deploy#logs) records with its reason, and an upstream's authorization denial passes through per [Upstream error messages](/docs/en/claude-apps-gateway-config#upstream-error-messages)

Before v2.1.273, a 403 on a gateway session showed the generic `Please run /login` or `Failed to authenticate` message instead, and signing in again didn't clear the refusal.

## Network and connection errors

Most of these errors mean a network request from Claude Code failed to reach its destination, or something between Claude Code and the API altered the response on its way back; where an entry also has a local cause, such as a failed archive write, its body says so. They usually originate in your local network, proxy, or firewall, or in the cloud environment's network policy.

### Unable to connect to API

The TCP connection to the API failed or never completed. For the common connection error codes, the message names the kind of failure and keeps the code in parentheses:

```text theme={null}
Unable to connect to API. Check your internet connection
Connection refused — a firewall or proxy may be blocking it (ConnectionRefused)
Can't reach the API server — check your internet or DNS (ENOTFOUND)
No internet route — check your connection or VPN (EHOSTUNREACH)
Couldn't connect through your proxy (ERR_PROXY_TUNNEL) — the proxy refused the tunnel: check its credentials and that it allows this host
Connection dropped (ECONNRESET)
Request timed out. Check your internet connection and proxy settings
```

A code that Claude Code doesn't recognize appears as `Unable to connect to API` followed by the code in parentheses. Some of these messages can show more than one code: `Connection refused` can show `ConnectionRefused` or `ECONNREFUSED`, for example, and `Can't reach the API server` can show `ENOTFOUND` or `FailedToOpenSocket`.

Before v2.1.227, each of these coded messages read `Unable to connect to API` followed by the code, for example `Unable to connect to API (ECONNREFUSED)`.

Common causes include no internet access, a VPN that blocks `api.anthropic.com`, or a required corporate proxy that is not configured.

**What to do:**

* Confirm you can reach the API host from the same shell by running `curl -I https://api.anthropic.com`. On Windows PowerShell use `curl.exe -I https://api.anthropic.com` so the built-in `Invoke-WebRequest` alias is not used.
* If you are behind a corporate proxy, set `HTTPS_PROXY` before launching Claude Code and see [Network configuration](/docs/en/network-config)
* If you route through an LLM gateway or relay, set [`ANTHROPIC_BASE_URL`](/docs/en/env-vars) to its address. See [Connect Claude Code to an LLM gateway](/docs/en/llm-gateway-connect) for setup.
* If `ANTHROPIC_BASE_URL` already points at your gateway and every request ends in `Connection dropped`, check that your gateway and its upstream accept [tool search](/docs/en/mcp#tool-search-through-a-gateway) fields. By default, Claude Code sends `defer_loading` tool fields and `tool_reference` blocks, with the `anthropic-beta` header that enables them. Before v2.1.304, tool search was off behind a gateway unless you turned it on with `ENABLE_TOOL_SEARCH`.
* Ensure your firewall allows the hosts listed in [Network access requirements](/docs/en/network-config#network-access-requirements)
* Intermittent failures are [retried automatically](#automatic-retries)

If `curl` succeeds but Claude Code still fails, the cause is usually something between the runtime and the network rather than the network itself:

* Check whether `ANTHROPIC_BASE_URL` is set by running `echo $ANTHROPIC_BASE_URL`, or `echo $env:ANTHROPIC_BASE_URL` in PowerShell, and look for it in the `env` block of your [settings files](/docs/en/settings). When it's set, Claude Code sends model requests to that address instead of `api.anthropic.com`, so a leftover value pointing at a local proxy or gateway that's no longer running produces `Connection refused` even though `curl` reaches the API. Remove it from your shell profile or settings and start Claude Code from a new terminal.
* On Linux and WSL, check `/etc/resolv.conf` for an unreachable nameserver. WSL in particular can inherit a broken resolver from the host.
* On macOS, a VPN client that was disconnected or uninstalled can leave a tunnel interface or routing rule behind. Check `ifconfig` for stale `utun` interfaces and remove the VPN's network extension in System Settings.
* Docker Desktop and similar container runtimes can intercept outbound traffic. Quit them and retry to rule this out.

### Unable to connect to Anthropic services

During first-run setup, Claude Code checks that it can reach `api.anthropic.com` and `platform.claude.com` before showing the sign-in step. When either check fails, Claude Code prints the reason and exits.

```text theme={null}
Unable to connect to Anthropic services
Failed to connect to api.anthropic.com: ECONNREFUSED
Connection to api.anthropic.com timed out after 10 seconds
A proxy is configured via HTTPS_PROXY. Check that it allows connections to the host above.
```

Claude Code sends the check through the same [proxy configuration](/docs/en/network-config) as API requests and gives each probe 10 seconds. When the failed probe went through a proxy, the message names the environment variable that configured it, such as `HTTPS_PROXY`. Before v2.1.222, the check used a different proxy transport with no timeout: behind a proxy URL with the `https://` scheme, it could stall on `Checking connectivity...` indefinitely and then fail even though API requests through the same proxy succeed.

Claude Code skips this check when a [managed settings file, MDM policy, or policy helper](/docs/en/managed-settings) sets [`forceLoginMethod`](/docs/en/settings-reference#forceloginmethod) to `"gateway"`, or sets [`forceLoginGatewayUrl`](/docs/en/settings-reference#forcelogingatewayurl) without `forceLoginMethod`. With either configuration, Claude Code opens the sign-in step on the **Cloud gateway** screen rather than an Anthropic sign-in method. Claude Code also skips the check when a managed settings source on the machine exists but can't be read, since that source may hold the gateway configuration. Before v2.1.247, Claude Code ran the check under this configuration too, and exited with this error when Anthropic's endpoints were unreachable.

Claude Code also skips the check on a machine with no managed settings when your own `~/.claude/settings.json` [names a gateway](/docs/en/claude-apps-gateway#set-the-gateway-url-in-user-settings) with `forceLoginMethod` and `forceLoginGatewayUrl`. Before v2.1.295, Claude Code ran the check in that case.

**What to do:**

* If the message names a proxy variable, check that its value points at the right proxy and ask your network team to allow HTTPS connections through it to the host in the message. See [Network configuration](/docs/en/network-config).
* Work through the checks in [Unable to connect to API](#unable-to-connect-to-api). The `curl` test and firewall guidance there apply to this check too.
* If your network is open and the failure persists, Claude Code may not be [available in your country](https://www.anthropic.com/supported-countries)

### Socket is closed

`Socket is closed` means the connection carrying a streaming response was closed while the response was still arriving. The most common cause is a corporate proxy on Windows dropping an established tunnel mid-response.

Depending on how far the response had progressed, Claude Code retries the request, keeps what Claude produced, or ends the turn. See [Automatic retries](#automatic-retries).

Before v2.1.214, Claude Code didn't retry this failure, and the turn stopped with an error containing `Socket is closed`.

**What to do:**

* If you see this error, update to v2.1.214 or later with `claude update`, then send your message again
* If turns keep failing behind the same proxy after updating, work through [Unable to connect to API](#unable-to-connect-to-api) and check the proxy setup in [Network configuration](/docs/en/network-config)

### API returned an empty or malformed response

Claude Code shows this error when its non-streaming retry of a failed streaming request gets an HTTP success status but the body isn't a Claude API message: commonly an HTML error or sign-in page, an empty body, or JSON in another format. A proxy, gateway, or network sign-in page answering in the API's place is the usual source. Claude Code doesn't retry the request, and the turn ends with this error.

```text theme={null}
API returned an empty or malformed response (HTTP 200) — check for a proxy or gateway intercepting the request.
```

After that opening, the message reports what came back and which request failed:

* A `Response:` clause with the content type, the kind of body, such as `body is an HTML page` or `empty body`, its size in bytes, and whether the response carried an Anthropic request id. When the response names a recognizable server, such as `nginx` or `cloudflare`, or carries intermediary headers, such as `cf-ray` or `via`, the clause lists those too.
* A sentence naming the failed streaming request's id and the failure that triggered the retry. When a stream had opened before the failure, it also reports how many stream events arrived and, if any did, how long the stream had been silent when the attempt failed.

Before v2.1.234, the message ended after `intercepting the request`.

Before v2.1.271, a reply that carried a valid API message under a non-JSON content type such as `text/plain` also ended the turn with this error. Some LLM gateways use that content type for the non-streaming reply.

**What to do:**

* Read the `Response:` clause to see which system answered. An HTML body, no Anthropic request id, or a named server such as `nginx` or `cloudflare` means that something between Claude Code and the API replied in its place
* If you route through an [LLM gateway](/docs/en/llm-gateway-connect#troubleshoot-gateway-errors), test the route with a direct request and fix the hop that returns the non-API response
* On a network with a sign-in page, such as guest Wi-Fi, complete the sign-in in a browser, then retry
* If only the non-streaming route through your gateway is broken, set [`CLAUDE_CODE_DISABLE_NONSTREAMING_FALLBACK=1`](/docs/en/env-vars#variables) to turn off this fallback, except when the streaming endpoint itself returns `404`, where Claude Code still falls back

### Streaming response ended before any complete data was received

A streaming response from your model provider completed without delivering any usable data, so Claude Code re-sent the request without streaming to finish the turn. Claude Code shows the warning once per session, in interactive sessions only. Before v2.1.239, Claude Code silently retried without streaming.

```text theme={null}
Streaming response ended before any complete data was received. Retrying without streaming. If this keeps happening, check any proxy or gateway between Claude Code and your model provider.
```

Claude Code sends each affected request twice: the empty streaming attempt and the retry. The usual cause is a proxy or gateway that consumes or transforms the streaming response body on its way back.

**What to do:**

* Configure any proxy or gateway between Claude Code and your model provider to pass streaming response bodies and their headers through unmodified
* On [Amazon Bedrock](/docs/en/amazon-bedrock), see [Streaming errors behind a gateway or proxy](/docs/en/amazon-bedrock#streaming-errors-behind-a-gateway-or-proxy) for the header and body requirements

### Bedrock streaming response has an unexpected content-type

A gateway or proxy between Claude Code and [Amazon Bedrock](/docs/en/amazon-bedrock) is transforming the streaming response body or its `Content-Type` header. Amazon Bedrock streams responses as `application/vnd.amazon.eventstream`. Rather than decode a body it can't read, Claude Code rejects a successful streaming response that reports a different content-type. Claude Code doesn't retry the request.

```text theme={null}
Bedrock streaming response has content-type "text/event-stream"; expected "application/vnd.amazon.eventstream". A gateway or proxy between Claude Code and Bedrock is likely transforming the response body — Bedrock's binary event-stream format must be passed through unmodified. Set CLAUDE_CODE_DISABLE_BEDROCK_CONTENT_TYPE_GUARD=1 to suppress this check while the gateway is being fixed.
```

Before v2.1.208, the same misconfiguration surfaced as `API Error: Truncated event message received` after the whole response had been buffered.

**What to do:**

* Configure the gateway to pass the `InvokeModelWithResponseStream` response body and its `Content-Type` header through unmodified. An intermediary that re-emits the stream as server-sent events is a common cause.
* Setting [`CLAUDE_CODE_DISABLE_BEDROCK_CONTENT_TYPE_GUARD=1`](/docs/en/env-vars) hides this error, but Claude Code doesn't decode a binary body under a rewritten header, so those requests fall back to a slower non-streaming path. See [Streaming errors behind a gateway or proxy](/docs/en/amazon-bedrock#streaming-errors-behind-a-gateway-or-proxy).

### SSL certificate errors

If you see an SSL certificate error, Claude Code couldn't verify the TLS certificate it received.

The message starts like one of these examples, then says what to fix:

```text theme={null}
Unable to connect to API: SSL certificate verification failed (UNABLE_TO_GET_ISSUER_CERT_LOCALLY). The certificate isn't trusted. ...
Unable to connect to API: SSL certificate verification failed (SELF_SIGNED_CERT_IN_CHAIN). The certificate isn't trusted. ...
```

Before v2.1.361, the `SELF_SIGNED_CERT_IN_CHAIN` message began with `Unable to connect to API: Self-signed certificate detected`. Before v2.1.273, both example messages ended at `Check your proxy or corporate SSL certificates`, without the OpenSSL code or the `NODE_EXTRA_CA_CERTS` hint.

During `/login` and the startup connectivity check, the same failure produces a different message:

```text theme={null}
SSL certificate error (UNABLE_TO_GET_ISSUER_CERT_LOCALLY). The certificate isn't trusted. ...
```

On [Amazon Bedrock](/docs/en/amazon-bedrock), the requests Claude Code itself sends to AWS, such as the STS and SSO role-credential calls, model discovery, and the setup wizard's checks, depend on the same certificate configuration. See [Certificate errors behind a TLS-inspecting proxy](/docs/en/amazon-bedrock#certificate-errors-behind-a-tls-inspecting-proxy).

**What to do:**

* If the message says to set `NODE_EXTRA_CA_CERTS` and you're behind a TLS-inspecting proxy or private CA, export your organization's CA bundle and point Claude Code at it with `NODE_EXTRA_CA_CERTS=/path/to/ca-bundle.pem`
* See [Network configuration](/docs/en/network-config#custom-ca-certificates) for full setup instructions
* If you see `INVALID_PURPOSE`, ask your IT team to reissue any root or intermediate certificate that isn't marked as a certificate authority or doesn't allow server authentication. Then replace the old copies in your CA bundle
* Don't set `NODE_TLS_REJECT_UNAUTHORIZED=0`, which disables certificate validation entirely

### Host not allowed in a cloud session

In a cloud session or cloud scheduled task, a `403` or a DNS error such as `ENOTFOUND` can mean that the requested host isn't on the [cloud environment's allowlist](/docs/en/cloud-environments#access-levels). To confirm, check the host against that list. A `403` with this header confirms the block, but not every blocked request's `403` has it:

```text theme={null}
HTTP 403
x-deny-reason: host_not_allowed
```

You may also see a TLS certificate that doesn't match the destination's real certificate. Cloud sessions route outbound traffic through a proxy that enforces the network policy, so a mismatched certificate means the proxy terminated the connection, not the destination.

This error is not a client-side network problem. Cloud sessions and [cloud scheduled tasks](/docs/en/routines) run inside a sandboxed VM whose outbound traffic through the session's network is filtered to the [cloud environment's](/docs/en/cloud-environments) allowlist:

* **GitHub and connector traffic**: [GitHub operations](/docs/en/cloud-environments#github-proxy) and MCP connector traffic use separate channels, which is why they can keep working while other hosts are blocked
* **Default environment**: the **Default** environment uses **Limited** access with **Allow package managers** checked. Its sessions reach the [default allowlist](/docs/en/cloud-environments#default-allowed-domains) of package registries, cloud provider APIs, container registries, and common development domains.

**What to do:**

If your organization has the unified HIPAA configuration applied, skip these steps and follow [Network access with that configuration](/docs/en/cloud-environments#network-access-with-the-unified-hipaa-configuration).

These steps change one of your own environments. An [organization-shared environment](/docs/en/cloud-environments#organization-shared-environments) opens read-only in the selector, so ask an Owner to change its network access from the **Cloud environments** page in [admin settings](https://claude.ai/admin-settings).

* Open your environment for editing, either from the [cloud scheduled task's form](/docs/en/routines#environments-and-network-access) or from the [environment selector](/docs/en/cloud-environments#configure-your-environment) where you start cloud sessions.
* In the **Edit cloud environment** dialog, select **Limited** under **Network access**, then add the blocked domain to **Allowed domains**. Enter one domain per line. Check **Allow package managers** to allow the [default allowlist](/docs/en/cloud-environments#default-allowed-domains) alongside your own domains. Select **Full** instead if you want unrestricted access.
* Click **Save changes**. The next run uses the updated allowlist. For a cloud session that's already open, see [when a network access change reaches existing sessions](/docs/en/cloud-environments#network-access).

See [Network access](/docs/en/cloud-environments#network-access) for access levels and the default allowlist. Local CLI sessions are not affected by this policy.

### The proxy refused the connection

You see this message when Claude reads an [artifact](/docs/en/artifacts) through the proxy you set in `HTTPS_PROXY` or a related [proxy variable](/docs/en/network-config#environment-variables). Artifact content comes from `*.frame.claudeusercontent.com`, so Claude Code first sends the proxy a `CONNECT` request asking it to open a tunnel to that host. When the proxy refuses, nothing reaches the host, and the message carries the proxy's HTTP status:

```text theme={null}
artifact content fetch failed (proxy refused the connection: HTTP 407)
artifact content fetch failed (proxy refused the connection: HTTP 403)
the proxy refused the connection to the artifact's content host (HTTP 502)
```

The status is the proxy's answer to the `CONNECT`. The host never answered, so each status points at a different fix:

* `HTTP 407`: the proxy requires credentials it didn't get. Put them in the proxy URL, as [Basic authentication](/docs/en/network-config#basic-authentication) shows.
* `HTTP 403`: the proxy refuses to tunnel to `*.frame.claudeusercontent.com`. Ask whoever runs the proxy to allow that host, which [Network access requirements](/docs/en/network-config#network-access-requirements) lists.
* Any other status, such as `HTTP 502`: the proxy didn't open the tunnel for its own reason, such as failing to reach the host. Look the status up in the proxy's logs.
* `unreadable reply`, or other text that ends in `readable reply`, in place of a status: the server at the proxy address didn't answer with an HTTP status line. Check that the address is an HTTP proxy and that the proxy is running.

**What to do:**

* Check the address and credentials in the proxy variable, as [Proxy configuration](/docs/en/network-config#proxy-configuration) describes, then run `curl -x http://proxy.example.com:8080 -I https://api.anthropic.com` from the shell you start Claude Code in, using your own proxy URL. On Windows PowerShell, run `curl.exe`. If this probe fails the same way, fix the proxy setup first. If it succeeds, the refusal is specific to the artifact host.
* If your network lets Claude Code reach the artifact host directly, add `.frame.claudeusercontent.com` to [`NO_PROXY`](/docs/en/network-config#environment-variables). Keep the entry that narrow: a broader `.claudeusercontent.com` entry also bypasses the proxy for `bridge.claudeusercontent.com`, which organizations with [IP allowlisting](/docs/en/network-config#organization-ip-allowlists-and-proxy-egress) need to keep on the proxy.

Before v2.1.238, Claude Code reported a refused tunnel as a generic network error.

### The cloud environments service returned an empty or unexpected response

Claude Code requests your [cloud environments](/docs/en/cloud-environments) list at several points, such as when you create a cloud session from the CLI or run [`/remote-env`](/docs/en/cloud-environments#select-an-environment-from-the-cli). When it can't read the server's answer, it shows one of these messages:

```text theme={null}
The cloud environments service returned an empty response (HTTP 200 with no body). This is usually temporary — try again in a moment.
The cloud environments service returned a response in an unexpected format (HTTP 200 with a non-JSON body). This is usually temporary — try again in a moment.
The cloud environments service returned a response in an unexpected format (HTTP 200 without a usable environments list). This is usually temporary — try again in a moment.
```

**What to do:**

* Retry the action. Claude Code requests the list again each time
* If the message keeps appearing, check [status.claude.com](https://status.claude.com) for active incidents

Before v2.1.236, Claude Code showed a raw JavaScript TypeError instead of these messages.

### Failed to fetch session from Sessions API

This message means Claude Code found the [cloud session you asked to pull into your terminal](/docs/en/claude-code-on-the-web#from-cloud-to-terminal) but couldn't read its conversation history from Anthropic's servers, so it didn't open it:

```text theme={null}
Failed to fetch session from Sessions API: Failed to fetch session logs
```

You see it after `claude --teleport`, `/teleport`, or choosing the session in the [`/tasks`](/docs/en/commands) list. `claude --teleport <session-id>` prints it and exits with code 1.

**What to do:**

* Run the same teleport again. If it fails the same way, [report the problem](#report-an-error)

Before v2.1.296, Claude Code didn't retry a failed read, and after one it could open the session with an empty conversation and report success instead of printing this message.

### Couldn't load the history of cloud session

This message means Claude Code found the [cloud session you asked to pull into your terminal](/docs/en/claude-code-on-the-web#from-cloud-to-terminal), but the request for its conversation history came back as not found:

```text theme={null}
Couldn't load the history of cloud session session_01HJKLMNOPQRSTUVWXYZ. Check it at https://claude.ai/code/session_01HJKLMNOPQRSTUVWXYZ?from=cli
```

**What to do:**

* Open the link in the message to check the session in your browser. If it opens there and the same teleport fails this way again, [report the problem](#report-an-error).

### Couldn't reconnect to your Remote Control session

For the cause and the fix, see [this message in Remote Control troubleshooting](/docs/en/remote-control#couldnt-reconnect-to-your-remote-control-session).

### Sessions ended while this machine was offline

Claude Code shows this message in the terminal running [`claude remote-control`](/docs/en/remote-control#start-a-remote-control-session) after your machine was offline long enough that the server cleaned up the Remote Control environment your machine was serving. The sessions in that environment ended, and you can't resume them. The count is the number of sessions that ended.

```text theme={null}
2 sessions ended while this machine was offline — the environment was cleaned up on the server and can't be resumed.
```

**What to do:**

* When Claude Code lists kept worktrees under this message, pick up any uncommitted work from them
* Run `claude remote-control` to start a fresh environment

### Couldn't share the transcript

After you agree to share your session transcript from a survey prompt, such as the [session quality survey](/docs/en/data-usage#session-quality-surveys), Claude Code uploads it to Anthropic, or saves a local archive instead on third-party providers, on [Claude apps gateway](/docs/en/claude-apps-gateway) sessions, and when no Anthropic credentials are available. This message means the share didn't complete.

```text theme={null}
Couldn't share the transcript.
```

The upload must fit an 8 MiB limit. On a long session, Claude Code progressively drops parts of the share. You see this message when no reduced version can be sent or a network or server error stops the upload. When Claude Code saves a local archive instead, the message means it couldn't write the archive.

**What to do:**

* Run `/feedback` to send the transcript with a description of what happened. See [Report an error](#report-an-error) if `/feedback` is unavailable in your environment
* If other requests are failing too, check your network connection and see [Unable to connect to API](#unable-to-connect-to-api)

### Couldn't send feedback

A message starting `Couldn't send feedback` means the feedback service didn't confirm the report you submitted from the [`/feedback`, `/bug`, or `/share` dialog](/docs/en/commands#all-commands). Treat it as not received. When a sentence about your organization follows the colon, your organization refuses feedback.

The second example is an organization's refusal:

```text wrap theme={null}
Couldn't send feedback (couldn't reach the service). If it keeps failing, you can file at https://github.com/anthropics/claude-code/issues instead.

Couldn't send feedback: Feedback has not been enabled for your organization. To report a bug, open an issue at https://github.com/anthropics/claude-code/issues. Issues are public, so leave out anything confidential.
```

**What to do:**

* **Not signed in**: the message continues `: not signed in. Run /login, then retry.` Run `/login`, then send again
* **Your organization's refusal**: for example `: Feedback has not been enabled for your organization.` or `: Feedback collection is not available for organizations with custom data retention policies.` `/feedback` can then answer that it's [disabled by your organization's policy](#feedback-is-disabled-by-your-organizations-policy) for seven days
* **Refused credentials**: the message continues `: the sign-in this session uses is not allowed to send feedback` or `: the server did not accept the credentials this session uses`. Run `/status` at the Claude Code prompt to see which login, token, or API key this session sends
* **`(request timed out)` or `(couldn't reach the service)` straight after `Couldn't send feedback`**: send the report again. The dialog keeps your text. If other requests are failing too, check your network connection and see [Unable to connect to API](#unable-to-connect-to-api). If it keeps failing, file the report at [github.com/anthropics/claude-code/issues](https://github.com/anthropics/claude-code/issues)
* **`(server returned <status>)`, or no reason, straight after `Couldn't send feedback`**: the status is the service's response code. The service's own message follows it when one was sent, as in `(server returned 403: Access Forbidden)`. If it keeps failing, file the report at [github.com/anthropics/claude-code/issues](https://github.com/anthropics/claude-code/issues)

Issues at github.com/anthropics/claude-code are public, so leave out code, transcripts, and anything else confidential when you open one.

Before v2.1.281, every send failed with this message once a Remote Control **Stop** or an urgent cross-session message had arrived while the dialog was open. On those versions, close the dialog, reopen it, and send again.

### MCP server connection timed out during a sleep or clock change

This message means a connection to an [MCP server](/docs/en/mcp) timed out, and Claude Code found that your system clock jumped forward during the attempt:

```text theme={null}
MCP server "<name>" connection timed out. Your computer went to sleep or its clock changed while connecting.
```

Claude Code can't tell whether your computer slept or its clock was set forward, so the message names both.

**What to do:**

Connect to the server again, and keep your computer awake until the attempt finishes. If the server connects, you have nothing to fix.

* **In an interactive session**: run `/mcp`, select the server, and select **Reconnect**
* **In your shell**: run the [`claude -p`](/docs/en/headless), [`claude mcp list`](/docs/en/mcp#managing-your-servers), or `claude mcp get` command again. If the server then fails with a message that starts `Skipping connection (recent failure cached`, wait 15 minutes and run the command again.
* **In an [Agent SDK](/docs/en/agent-sdk/overview) application**: call [`reconnectMcpServer()`](/docs/en/agent-sdk/typescript#methods) in TypeScript or [`ClaudeSDKClient.reconnect_mcp_server()`](/docs/en/agent-sdk/python#methods) in Python
* **If the server fails again**: if the message differs from this one, see [what to check when an MCP server doesn't connect](/docs/en/mcp-quickstart#troubleshooting). If this message comes back although your computer stayed awake and nothing changed its clock, see [Report an error](#report-an-error).

Before v2.1.307, Claude Code showed a timeout message such as `MCP server "<name>" connection timed out after <N>ms` instead of this one.

## Request errors

These errors relate to the content of your request. Most come back from the API after it rejected the request; a few are produced locally by Claude Code before any request is sent.

### Prompt is too long

The conversation plus attached files exceeds the model's context window.

```text theme={null}
Prompt is too long
```

In an interactive session, Claude Code shows this error as:

```text theme={null}
Context limit reached · /compact or /clear to continue
```

The line names only `/clear` when [`DISABLE_COMPACT`](/docs/en/env-vars) is set. Longer forms of the error, such as the compaction-failed form below, keep the `Prompt is too long ·` wording. In `-p` output and the transcript, the text stays `Prompt is too long`.

When you turned auto-compact off in your [user settings](/docs/en/settings-reference#autocompactenabled), the line also says so:

```text theme={null}
Context limit reached · /compact or /clear to continue · auto-compact is off · /config to turn it on
```

The **Auto-compact** toggle in `/config` writes `autoCompactEnabled` to user settings. The hint appears only when a `/config` change would take effect. For example, it doesn't appear when [`DISABLE_AUTO_COMPACT`](/docs/en/env-vars) or [`DISABLE_COMPACT`](/docs/en/env-vars) turned auto-compact off. It also doesn't appear when a higher-precedence scope, such as project or managed settings, set `autoCompactEnabled` to `false`. Before v2.1.235, the line carried no auto-compact hint.

Amazon Bedrock reports this condition as `Input is too long for requested model.`, which Claude Code handles the same way. Before v2.1.217, Claude Code didn't recognize the Bedrock wording, so auto-compact never triggered on it and `/compact` failed with the same error.

A [Claude apps gateway](/docs/en/claude-apps-gateway-config#upstream-error-messages) reports this condition as `capability_rejected: prompt_too_long` when a cloud upstream rejects the request in the provider's own error shape. Claude Code treats the token the same as `Prompt is too long`. Before v2.1.228, Claude Code didn't recognize the token, so auto-compact didn't trigger on it.

When automatic compaction ran on this turn and failed on an underlying error, such as an unavailable model or an authentication failure, the message names that error after a separator:

```text theme={null}
Prompt is too long · automatic compaction failed: <the underlying error>
```

Resolve the named error first; `/compact` fails on the same error until you do. Before v2.1.229, a failed automatic compaction surfaced `Prompt is too long` without the cause.

When automatic compaction runs on this error, it normally summarizes your oldest exchanges and keeps the newest. As a last resort, Claude Code summarizes differently:

* When it can't summarize any whole exchange, Claude Code keeps your newest prompt word for word and summarizes everything before it.
* In that case, when the conversation doesn't end with your prompt, Claude Code summarizes the whole conversation instead.

Claude Code skips this recovery when the content it would carry forward holds no model reply and less than about 1,000 tokens of your own text, such as a short retry sent after an oversized paste. Run `/clear` to start fresh. Before v2.1.269, compaction failed whenever it couldn't summarize a whole exchange, so a session in that state hit this error again on every turn.

If you see one of the messages below, your conversation is a single exchange, with no earlier turns to summarize.

When the API doesn't report token counts in its error, the message quotes the provider's error after `the provider said:` or reads:

```text theme={null}
Prompt is too long · this conversation is a single exchange and cannot be compacted — the request size comes mostly from system prompt, tool definitions, or attachments.
```

When the API reports token counts in its error, Claude Code compares them with its own estimate of the conversation's size to tell which is most of the request: the conversation's own content, or the system prompt, tool definitions, and attachment content that Claude Code sends with it. When the conversation's own content is most of the request, the message reads:

```text theme={null}
Prompt is too long · the request is ~<request tokens> tokens (limit <limit>) and this conversation's own content is most of it. A single-exchange conversation cannot be compacted; start with less content (smaller files or pasted text).
```

When most of the request is outside the conversation, the message reads:

```text theme={null}
Prompt is too long · the request is ~<request tokens> tokens (limit <limit>) but this conversation is only ~<conversation tokens> tokens — the rest is system prompt, tool definitions, and attachment content. A single-exchange conversation cannot be compacted; reduce attached files/tools or start with less context.
```

Before v2.1.162, Claude Code attempted the compaction anyway and surfaced the bare `Prompt is too long` when it failed.

**What to do:**

* Run `/compact` to summarize earlier turns and free space, or `/clear` to start fresh. If `/compact` answers `Not enough messages to compact.`, the conversation is a single exchange with nothing earlier to summarize, so the space is taken by that one prompt and what Claude Code sends with every request: run `/clear` and resend with less pasted text or smaller attachments, or reduce the tool definitions and memory files using the steps below
* Run `/context` to see a breakdown of what is consuming the window: system prompt, tools, memory files, and messages
* Disable MCP servers you are not using with `/mcp disable <name>` to remove their tool definitions from context
* Trim large `CLAUDE.md` memory files, or move instructions into [path-scoped rules](/docs/en/memory#path-specific-rules) that load only when relevant
* Auto-compact is on by default and normally prevents this error. If you turned it off in `/config` or with [`DISABLE_AUTO_COMPACT`](/docs/en/env-vars), turn it back on. If you keep it off, run `/compact` yourself before the window fills.
* If Claude Code warned that it doesn't recognize your model ID, the warning can name the window it assumed. When the model's real window differs, [give Claude Code the real window](/docs/en/model-config#correct-the-window-for-a-gateway-or-custom-model-id).
  * If you use a custom [`ANTHROPIC_BASE_URL`](/docs/en/env-vars) and the error starts with `Prompt is too long · automatic compaction failed`, [set the model's context window](/docs/en/model-config#correct-the-window-for-a-gateway-or-custom-model-id) or [update](/docs/en/setup#update-claude-code) to v2.1.299 or later. Before v2.1.299, Claude Code ended the turn with that message near the assumed 200K window instead of sending the request.
* If the error appeared right after you stopped Claude while it was compacting the conversation, your conversation is unchanged and still large enough to need compacting. Run `/compact` and send your message again. To keep the error from recurring, [update Claude Code](/docs/en/setup#update-claude-code) to v2.1.304 or later. Before v2.1.304, stopping at that moment could end the turn with this error.
* On v2.1.305, with many MCP tools and a direct connection to the Anthropic API, this error can hide an unrelated 400 or 422 error from the API. [Update Claude Code](/docs/en/setup#update-claude-code) to v2.1.306 or later to see the original error.

See [Explore the context window](/docs/en/context-window) for an interactive view of how context fills up.

### Context exceeds the token limit

`/context` shows this warning at the top of its output when the conversation has grown past the model's context window:

```text theme={null}
Context exceeds the 200k-token limit by 94k tokens — run /compact or /clear to continue.
```

After a `Context exceeds` warning, you don't need to run either command while [auto-compact](/docs/en/settings-reference#autocompactenabled) is on, which is the default:

* **Auto-compact on**: send your next message. If it still fails with [`Prompt is too long`](#prompt-is-too-long), see that entry.
* **Auto-compact off**: in the session, run `/compact` if the warning names it, or `/clear` to start over. Until you run one, messages fail with `Context limit reached`, or `Prompt is too long` in `-p` output.

When the limit you exceeded is a compaction window, such as the 200K boundary on 1M-context models, the warning reads differently. A compaction window can sit below the model's context window, so requests past it can still succeed.

```text theme={null}
Context is 94k tokens past the 200k-token compaction window — run /compact to reduce usage.
```

Both forms name `/clear` instead of `/compact` when you have set [`DISABLE_COMPACT`](/docs/en/env-vars).

**What to do:**

* **After a compaction-window warning**: in a multi-turn conversation, run `/compact` to summarize earlier turns and free space. To start fresh instead, run `/clear`.
* For more ways to reduce usage, see [Prompt is too long](#prompt-is-too-long)

Before v2.1.216, `/context` showed usage above 100% with no warning line explaining what that meant or how to recover.

### Request too large

The raw request body exceeded the API's 32MB limit before tokenization, usually because of large pasted content, tool results, or attachments. This limit is separate from the [context window](#prompt-is-too-long).

```text theme={null}
Request too large (max 32MB). Accumulated images and attachments in the conversation pushed the request over the limit. Run /compact, or double press esc to go back and remove attachments.
```

When the request went straight to the Claude API and the API itself rejected it, Claude Code measures the conversation and words the message by whether recovery can work. Through a proxy, gateway, or cloud provider you get the general message. The measured forms:

* `Request too large (max 32MB; 20.1MB of about 33.4MB is images or documents).`: images or documents pushed the request over the limit. Claude Code retries with them stripped.
* `Request too large for the API's 32MB request limit`: the messages alone are over the limit, so the message says `compacting cannot make it fit` and Claude Code doesn't retry. In [non-interactive mode](/docs/en/headless), the message tells you to reduce the input or start a new session instead.

Before v2.1.212, conversations with enough accumulated images failed on every turn with `Request too large (max 32MB). Double press esc to go back and try with a smaller file.` Before v2.1.229, Claude Code showed the attachment advice for every rejection, even when compacting couldn't help.

**What to do:**

* If the message says `compacting cannot make it fit`, press Esc twice to step back past the turn that added the large content, or run `/clear` to start fresh
* Otherwise, run `/compact`, which drops accumulated images and attachments
* Reference large files by path instead of pasting their contents, so Claude can read them in chunks
* For images, see [Image was too large](#image-was-too-large) below

### Image was too large

A pasted or attached image exceeds the API's size or dimension limits.

```text theme={null}
Image was too large. Double press esc to go back and try again with a smaller image.
API Error: 400 ... image dimensions exceed max allowed size
API Error: an image in the conversation could not be processed and was removed.
An image in the conversation exceeds the dimension limit for many-image requests (3000px). Run /compact to remove old images from context, or start a new session.
```

The `could not be processed and was removed` line means the API refused an image in the conversation, such as one over the size or dimension limits.

If one of these errors keeps coming back, update Claude Code. On older versions, an image error could repeat for reasons such as these:

* Before v2.1.299, in a long conversation with many images, Claude Code could remove the images you attached last instead of the one over the limit. The `was removed` line then repeated on every turn, and Claude didn't see your new images.
* Before v2.1.299, in VS Code, the Desktop app, and the Agent SDK, images you attached while Claude was working didn't get the resizing that other attached images get. They reached the API at their original size, which led to repeated image errors in long conversations.
* Before v2.1.166, a pasted image could remain in the conversation, and the same error then repeated on every subsequent message

**What to do:**

* Resize the image before pasting. The API accepts images up to 8000 pixels on the longest edge for a single image, or 3000 pixels when more than 20 images are in context.
* Take a tighter screenshot of the relevant region instead of the full screen
* For the `dimension limit for many-image requests` message, run `/compact` at the Claude Code prompt if the message names it, or start a new session with fewer images

The `dimension limit for many-image requests` message shows the pixel limit named in the API's error.

### Unable to resize image

Claude Code couldn't downscale an attached image before sending it to the API.

```text theme={null}
Unable to resize image — image processing is unavailable and dimensions could not be read from the file header. Please convert the image to PNG, JPEG, GIF, or WebP.
Unable to resize image — dimensions exceed the 2000x2000px limit and image processing failed. Please resize the image to reduce its pixel dimensions.
Unable to resize image (… raw, … base64). The image exceeds the … API limit and compression failed. Please resize the image manually or use a smaller image.
Unable to resize image — could not verify image dimensions are within the 2000x2000px API limit.
Unable to resize image — it is a CMYK JPEG, which Claude Code cannot decode, and at …px it is over the 2000x2000px limit, so it cannot be sent. Re-save it as an RGB PNG or JPEG and try again.
Unable to resize image — it is an animated WebP whose first frame Claude Code cannot decode, and at …px it is over the 2000x2000px limit, so it cannot be sent. Save its first frame as a PNG or JPEG and try again.
Unable to resize image — its pixels could not be decoded (the file may be damaged, or use an encoding Claude Code cannot read), and it is over the … API limit (… raw, … base64), so it cannot be sent. Re-save it as a PNG or JPEG and try again.
Unable to resize image — the file is incomplete, damaged or 0 pixels wide or high. If it is still being written, read it again later. If not, get a new copy.
```

Claude Code normally resizes large images automatically. These errors mean the image couldn't be decoded or resized to fit within the API limits.

The error you see can name a different pixel limit, such as `2576x2576px` where these examples say `2000x2000px`.

**What to do:**

* If the message asks you to convert the image, convert it to PNG, JPEG, GIF, or WebP and attach it again. Claude Code can verify dimensions for these formats from the file header, without decoding the image.
* If the message reports a dimension or size limit, resize or recompress the image below that limit before attaching.
* If the message names a cause, such as a CMYK JPEG, an animated WebP, or a possibly damaged file, follow the fix in the message.

### Request rejected as unprocessable by the model

The API refused the request as one the model can't process. The message is the API's own.

```text theme={null}
API Error: 400 Request rejected as unprocessable by the model (too many or oversized images, or unsupported parameters)
```

Claude Code v2.1.290 or later can remove older images and documents from a refused request and send it again. On earlier versions, a session with hundreds of images could fail with this error on every turn.

**What to do:**

* If the message keeps appearing in a conversation with images or documents, remove them yourself. Press Esc twice to step back past the turns that added them, or run `/clear` to start fresh.

### PDF errors

The PDF you attached couldn't be processed. The messages are shown here in their non-interactive form; in an interactive session they instead prompt you to double press esc and try again.

```text theme={null}
PDF too large (max 100 pages, 20MB). Try reading the file a different way (e.g., extract text with pdftotext).
PDF is password protected. Try using a CLI tool to extract or convert the PDF.
The PDF file was not valid. Try converting it to text first (e.g., pdftotext).
```

**What to do:**

* For oversized PDFs, ask Claude to read a page range with the Read tool instead of attaching the whole file, or extract text with a tool like `pdftotext` and reference the output file by path
* For protected or invalid PDFs, remove the password or re-export the file from its source application, then try again

When Claude reads a page range from a PDF with the Read tool, the read can fail with a different message:

```text theme={null}
pdftoppm is not installed. Install poppler-utils (e.g. `brew install poppler` or `apt-get install poppler-utils`) to enable PDF page rendering.
```

Page-range reads render pages with `pdftoppm`. Install poppler-utils with the command the message gives, or on other platforms a poppler build that puts `pdftoppm` on your `PATH`. See [Read tool behavior](/docs/en/tools-reference#read-tool-behavior) for which PDFs are read by page range.

### Extra inputs are not permitted

The endpoint that received the request rejected one of the request's fields as an input it doesn't accept, and the endpoint's message names that field.

```text theme={null}
API Error: 400 ... context_management: Extra inputs are not permitted
```

Claude Code sends beta-only fields such as `context_management` and tool search's `defer_loading` alongside an `anthropic-beta` header that enables them. When a gateway forwards the body but drops the header, the API sees fields it doesn't recognize. When a gateway forwards an Anthropic-format body to an upstream with a different schema, that upstream rejects such fields. [Beta header and body field pairs](/docs/en/llm-gateway-protocol#beta-header-and-body-field-pairs) covers both cases.

**What to do:**

* If the message contains `context_management: Extra inputs are not permitted`, [update Claude Code](/docs/en/setup#update-claude-code) to v2.1.304 or later. After you update, Claude Code answers this rejection by sending the request once more without the field. Before v2.1.304, Claude Code didn't retry this rejection.
* If the message names `defer_loading` or `tool_reference`, [update Claude Code](/docs/en/setup#update-claude-code) to v2.1.305 or later. Claude Code then answers this rejection by [sending the request once more](/docs/en/llm-gateway-protocol#retry-without-tool-search) without tool search fields.
* If your gateway drops the header, configure it to forward the `anthropic-beta` header. See [feature pass-through](/docs/en/llm-gateway-protocol#feature-pass-through) for what gateways must forward.
* As a fallback, set [`CLAUDE_CODE_DISABLE_EXPERIMENTAL_BETAS=1`](/docs/en/env-vars) before launching. [Disable pre-release capabilities](/docs/en/llm-gateway-protocol#disable-pre-release-capabilities) covers the exact scope.

Before v2.1.302, this error could also name the field `diagnostics` with no gateway involved. It appeared when a session that had already used the Anthropic API moved to Amazon Bedrock or Google Cloud's Agent Platform without a restart. For example, a session you left open moves to Bedrock when you run [`/setup-bedrock`](/docs/en/commands#all-commands) in another Claude Code window. On those versions, run `/clear` in that session or restart it.

### Tool input schema is invalid

A tool in the request declared an `input_schema` that fails the API's JSON Schema validation, so the API rejected the whole request. The number after `tools.` is the failing tool's position in the request's tool list, not a name you can look up.

```text theme={null}
API Error: 400 ... tools.N.custom.input_schema: JSON schema is invalid
API Error: 400 ... tools.N.custom.input_schema.properties: Property keys should match pattern '^[a-zA-Z0-9_.-]{1,64}$'
```

The first form means the schema isn't valid JSON Schema draft 2020-12. The second means a top-level property name doesn't match the pattern the message quotes.

Claude Code [excludes MCP tools whose input schema would fail this validation](/docs/en/mcp#tools-with-invalid-input-schemas) when it loads a server's tools, so requests normally never include one.

The error can still occur, such as when:

* [Feature flag fetching](/docs/en/env-vars#features-that-need-feature-flag-fetching) is on but the [flags haven't arrived](/docs/en/env-vars#first-session-after-an-install-or-upgrade). Before v2.1.328, the error could also occur with fetching off.
* The tool's schema declares a JSON Schema dialect other than draft 2020-12 in `$schema`.

**What to do:**

* If your Claude Code version is earlier than v2.1.300, run [`claude update`](/docs/en/setup#update-claude-code) in your shell. Before v2.1.300, Claude Code didn't [retry the request without the rejected tool's parameters](/docs/en/mcp#tools-whose-input-schema-the-api-refuses), so this error repeated on every request that included the tool.
* Remove or [disable](/docs/en/mcp#disable-a-server-without-removing-it) the MCP server that declares the invalid schema. The error names the tool only by position. On v2.1.216 or later, check each server's log for a line naming a tool whose input schema would be rejected. If no log names one, disable servers one at a time.
* If you maintain the server, fix the tool's `input_schema`. The schema must be valid JSON Schema, and top-level property names must be 1 to 64 characters long and use only ASCII letters and digits, `_`, `.`, and `-`. See [Tools with invalid input schemas](/docs/en/mcp#tools-with-invalid-input-schemas).

### MCP tool name over 128 characters

An MCP server lists a tool whose full name, such as `mcp__<server>__<tool>`, is longer than the 128 characters the API accepts. Claude Code [leaves that tool out of the tools it sends to Claude](/docs/en/mcp#tools-with-names-longer-than-128-characters), and the server's other tools keep working. In a session you start with `claude --debug` from your shell, Claude Code writes this message to the debug log at `~/.claude/debug/<session-id>.txt`:

```text theme={null}
Tool "mcp__<server>__<tool>" is not sent to Claude: its name has <N> characters and the API accepts at most 128
```

**What to do:**

* If you maintain the server, shorten the tool's name.
* If the server is in your [MCP configuration](/docs/en/mcp#mcp-installation-scopes), give it a shorter name there, such as `db` in place of `analytics-database`. Then update what refers to the server or its tools by the old name, such as [permission rules](/docs/en/permissions#mcp) and [hook matchers](/docs/en/hooks#match-mcp-tools).
* If a [plugin bundles the server](/docs/en/mcp#plugin-provided-mcp-servers), the tool's full name also includes the plugin name. Ask the plugin's maintainer to shorten the server or tool name.

Before v2.1.292, Claude Code sent the tool anyway, and the API rejected every request that included it with `API Error: 400 ... tools.N.custom.name: String should have at most 128 characters`.

### tool_use.name over 200 characters

A tool call in the conversation history carries a name longer than the 200 characters the API accepts in a request:

```text theme={null}
API Error: 400 ... tool_use.name: String should have at most 200 characters
```

Claude Code cuts such a name to 200 characters when the response arrives and when it loads a saved conversation, so the call fails with a [`No such tool available`](#no-such-tool-available) tool error and the conversation continues without this API error.

**What to do:**

* Run `claude update`, then resume the conversation. The updated version repairs the overlong name when it loads the transcript, so a conversation that was stuck works again.

Before v2.1.281, the overlong name stayed in the history and the API rejected every request that re-sent the conversation, including `/compact` and `--resume`, so this error repeated and the conversation was stuck.

### There's an issue with the selected model

The configured model name was not recognized or your account lacks access to it. The trailing hint, shown here in its interactive form, varies by surface.

```text theme={null}
There's an issue with the selected model (claude-...). It may not exist or you may not have access to it. Run /model to pick a different model.
```

**What to do:**

* **Interactive CLI**: run `/model` to pick from models available to your account.
* **Non-interactive mode (`-p`)**: pass `--model` with a valid alias or ID, or set [`ANTHROPIC_MODEL`](/docs/en/env-vars). The error text shows `Run --model` on this surface.
* **Agent SDK**: the error text omits the hint because the model is set programmatically. Set [`model` on `Options`](/docs/en/agent-sdk/typescript#options) in TypeScript or [`ClaudeAgentOptions(model=...)`](/docs/en/agent-sdk/python#claudeagentoptions) in Python, and handle the structured `model_not_found` error to surface your own retry or model picker.
* On the Anthropic API, use an alias such as `sonnet` or `opus` instead of a full versioned ID. An alias resolves to a default model that can change over time. On a third-party provider, [pin a current model version](/docs/en/model-config#pin-models-for-third-party-deployments).
* If the wrong model keeps coming back in the CLI, a stale ID is set somewhere. Check the places you can set a model in [priority order](/docs/en/model-config#setting-your-model) and remove the stale value.
* Before v2.1.206, an expired claude.ai login that could no longer be refreshed failed every model with this error. Run `/login` on those versions.
* If [`ANTHROPIC_BASE_URL`](/docs/en/env-vars) points at an [LLM gateway](/docs/en/llm-gateway) and every model fails this way, check that your gateway and its upstream accept [tool search](/docs/en/mcp#tool-search-through-a-gateway) fields. By default, Claude Code sends `defer_loading` tool fields and `tool_reference` blocks, with the `anthropic-beta` header that enables them. Before v2.1.304, tool search was off behind a gateway unless you turned it on with `ENABLE_TOOL_SEARCH`.
* For Google Cloud's Agent Platform deployments, see [Google Cloud's Agent Platform troubleshooting](/docs/en/google-vertex-ai#troubleshooting).

### Model is not a recognized model id

The string you passed to a model switch isn't one Claude Code can use as a model, so it refused the switch without sending a request and the session keeps its current model. You can get this error when a model is set through the [Agent SDK](/docs/en/agent-sdk/typescript) `setModel()` method, by an app that runs the Claude Code CLI for you, such as the [Desktop app](/docs/en/desktop), or when you pick a model from a device connected through [Remote Control](/docs/en/remote-control). Before v2.1.200, Claude Code saved the string and failed on the next request with [There's an issue with the selected model](#theres-an-issue-with-the-selected-model).

```text theme={null}
Model "Sonnet5" is not a recognized model id. Did you mean 'claude-sonnet-5'?
```

In this example an app sent the display name `Sonnet 5`, which the message repeats without its space. The trailing hint names the closest matching alias or model ID. When nothing is close enough, it reads `Run /model to see available models.` instead. In a session that the [Desktop app](/docs/en/desktop) starts for you, the no-match hint reads `Switch to a different model.`

When you switch through the Agent SDK or an app on the Anthropic API, only a string that can't be a model ID gets this error, such as a display name or an empty string.

When you pick a model from a Remote Control device, Claude Code checks the string locally. Any string that isn't a model alias, a model Claude Code lists or you configured, or an ID that starts with `claude-` gets this error, a mistyped ID such as `claud-sonnet-5` included. Before v2.1.260, this check didn't cover Remote Control picks, so an unrecognized string was applied and failed on the next request.

**What to do:**

* Run `/model` with no argument to open the picker and choose from the models available to your account, then pass the alias or ID shown there
* If you used an alias that only a newer Claude Code version supports, run `claude update`, or pass the model's full ID instead. The server can still require a minimum Claude Code version for that model; see [Claude Code does not support this model](#claude-code-does-not-support-this-model).
* A model saved before v2.1.200 isn't repaired by this check. If a stale value keeps coming back, remove it from the locations listed under [Setting your model](/docs/en/model-config#setting-your-model).
* On any provider other than the Anthropic API, or behind a gateway or custom `ANTHROPIC_BASE_URL`, only an empty string gets this error. Claude Code can still write the [unrecognized-model diagnostic line](#unrecognized-model-id-on-a-request) at request time, on every provider.

### Model not found

You switched to a model by name and Claude Code couldn't confirm that a model with that name exists. When the name isn't a [model alias](/docs/en/model-config#model-aliases) or another spelling Claude Code accepts locally, Claude Code verifies it with a minimal API request, and this error is usually your API endpoint's answer. With `/model <name>`, a name that can't be a model ID at all, such as one containing spaces, gets the same message.

```text theme={null}
Model 'claude-opus-9' not found
```

On providers with provider-specific model IDs, the message may add a `Try '...' instead` suggestion that names your provider's ID for a fallback model.

**What to do:**

* Run `/model` with no argument and pick from the models available to your account, or on the Anthropic API use a [model alias](/docs/en/model-config#model-aliases) such as `sonnet`
* If you typed a full ID, check it against your provider's model catalog. A newly launched model can be available on the Anthropic API before your provider or region offers it.
* In the Agent SDK, `setModel()` fails with this message and the session keeps running on its previous model. In the TypeScript SDK, call [`supportedModels()`](/docs/en/agent-sdk/typescript#query-object) to list the models you can switch to.
* Before v2.1.265, `/model` also rejected the `opusplan[1m]` alias spelling with this error. On those versions, update Claude Code, or set the model in [settings](/docs/en/model-config#setting-your-model) or with `--model` instead.

### Couldn't confirm model with the API

You switched models through the [Agent SDK](/docs/en/agent-sdk/typescript) `setModel()` method or an app that runs the Claude Code CLI for you, such as the [Desktop app](/docs/en/desktop), and the request that confirms the model ID with your API endpoint got no answer within 15 seconds. The session keeps its current model.

```text theme={null}
Couldn't confirm model "claude-sonnet-5" with the API, so the model was not changed. Try again, or run /model to see available models.
```

**What to do:**

* Switch to the model again
* If the switch keeps failing, check that Claude Code can reach your API endpoint; see [Network and connection errors](#network-and-connection-errors)

### API error when checking the picked model

You picked a model with `/model <name>`, or an app connected to the session requested the switch. The API refused the minimal request Claude Code sends to verify the model, for a reason that has no entry of its own, such as a rate limit or a server error. The session keeps its current model, and the message ends by saying so:

```text theme={null}
API error: 429 <the server's explanation> · model not changed
```

The middle of the message is the HTTP status and the server's own explanation.

**What to do:**

* Act on the server's explanation; for a rate limit or a 5xx status, wait and pick the model again
* The refusals with their own wording are covered by the surrounding entries, such as [Model not found](#model-not-found) and [Model is restricted by your organization's settings](#model-is-restricted-by-your-organizations-settings)

### Claude Opus is not available with the Claude Pro plan

Your active subscription plan does not include the model you selected.

```text theme={null}
Claude Opus is not available with the Claude Pro plan. If you have updated your subscription plan recently, run /logout and /login for the plan to take effect.
```

In a session the Claude Desktop app runs, the message says to `sign out and sign in again` instead of naming the commands.

**What to do:**

* Run `/model` and select a model your plan includes
* If you upgraded your plan recently and still see this, run `/logout` then `/login`. The stored token reflects your plan at the time you signed in, so upgrading on claude.ai does not take effect in an existing session until you re-authenticate.
* See [claude.com/pricing](https://claude.com/pricing) for which models each plan includes

### Auto mode needs a newer version of Claude Code

The API refused this [auto mode](/docs/en/permission-modes#eliminate-prompts-with-auto-mode) request because your Claude Code version is below the minimum it accepts, or because the request is missing auto mode's server-side check. For the date and version, see [When Claude Code's own classifier requests end](/docs/en/auto-mode-classifier-billing#when-the-fallback-ends).

The message starts with these words:

```text theme={null}
API Error: 400 Auto mode needs a newer version of Claude Code
```

**What to do:**

* Update Claude Code with the [steps for your install](#claude-code-does-not-support-this-model), then restart it or rerun your `claude -p` command
* On v2.1.345 or later, your gateway may be removing auto mode's server-side check: follow [Debug auto mode checks](/docs/en/llm-gateway-protocol#debug-auto-mode-checks)

### Claude Code does not support this model

The API refused the request with a 400 because your Claude Code version is below a required minimum. Either the model you selected requires a newer version, or a newer version is required for your organization. The 400 carries the error code `claude_code_version_too_old`, and the message says which minimum applies.

The per-model wording reads:

```text theme={null}
API Error: 400 Claude Code 2.1.219 does not support this model; version 2.1.255 or newer is required. Run 'claude update', or update the Claude desktop app, then try again.
```

The organization-wide wording reads:

```text theme={null}
API Error: 400 Claude Code 2.1.285 or later is required for your organization. You're on 2.1.240. Run 'claude update', or update the Claude desktop app, to continue. If your IT team manages updates, ask them for 2.1.285 or later.
```

The version the API checks is the one reported by the Claude Code binary that made the request.

**What to do:**

Update that binary, then start a new session. Where the binary came from decides how, except in a [self-hosted environment](/docs/en/self-hosted-environments-deploy#pin-the-version):

| The binary that made the request | How to update it |
| :- | :- |
| A Claude Code you installed | Run `claude update` |
| The Claude desktop app | Update the app |
| The binary the [VS Code extension](/docs/en/vs-code) bundles | Update the extension |
| The binary an Agent SDK package bundles | [Upgrade the SDK package](/docs/en/agent-sdk/hosting#runtime-dependencies), then restart your application. In a [compiled single-file executable](/docs/en/agent-sdk/typescript#compile-to-a-single-executable), rebuild it |

* If you run `claude update` on the [stable release channel](/docs/en/setup#configure-release-channel), it doesn't move you past the newest stable release, which can still be below the required minimum. Move to the latest channel, then update again. If your organization pins your channel or version through [managed settings](/docs/en/managed-settings), ask your admin to change it
* For the per-model wording, you can keep working in the current session by switching to another model: run `/model` in the CLI, call [`setModel()`](/docs/en/agent-sdk/typescript#query-object) on the TypeScript SDK's `Query` object in streaming input mode, or call [`set_model()`](/docs/en/agent-sdk/python#claudesdkclient) on the Python SDK's `ClaudeSDKClient`
* For the organization-wide wording, update before you continue

An earlier wording of the organization-wide message read `Claude Code ... is older than the minimum version required by your organization's policy`. If you see it, follow the steps for the organization-wide wording.

### Model is restricted by your organization's settings

Your organization admin has disabled this model in the claude.ai admin console, or managed settings exclude it through an [`availableModels`](/docs/en/model-config#restrict-model-selection) allowlist or a [`deniedModels`](/docs/en/model-config#block-specific-models-or-versions) list. The notice appears at startup when `--model`, `ANTHROPIC_MODEL`, or the `model` setting named the restricted model, and it names the model the session uses instead. If managed settings leave no permitted model for the session to use, see [Managed settings block the default model](#managed-settings-block-the-default-model). The substitution notice can also appear mid-session after an admin disables the model a session is running on in the claude.ai admin console.

```text theme={null}
Model "claude-opus-4-8" is restricted by your organization's settings. Using claude-sonnet-4-6 instead.
```

Typing `/model <name>` for a restricted model is rejected and the session keeps its current model. For a model disabled in the admin console, the rejection reads `Model '<name>' is restricted by your organization's settings. Run /model to choose a different model.` For a model that managed settings exclude, it reads `Model '<name>' is not available. Your organization restricts model selection.`

If the notice starts with a [subagent](/docs/en/sub-agents#choose-a-model), skill, or command name, only that one runs on the replacement model. Your session keeps its model.

Claude Code treats a model family alias, one of `opus`, `sonnet`, `haiku`, or `fable`, as a request for that family rather than for its newest version. On the Anthropic API and on [Claude Platform on AWS](/docs/en/claude-platform-on-aws), a restricted family alias resolves to the newest version of the family that your organization's settings permit, and the substitution notice names that version. Claude Code rejects `/model <alias>` only when every version of the family is restricted. Before v2.1.205, a family alias was substituted or rejected based on its newest version alone, even when an older version of the same family was allowed.

**What to do:**

* Run `/model` to pick from the models your organization allows. Restricted models are hidden from the picker.
* If the restricted model was set in `--model`, `ANTHROPIC_MODEL`, the `model` field of a settings file, or the `model` frontmatter of a [subagent](/docs/en/sub-agents#choose-a-model), skill, or command, remove or update that value so the notice doesn't recur
* If you need access to the restricted model, ask your organization admin to enable it. See [Organization model restrictions](/docs/en/model-config#organization-model-restrictions).

### Can't switch to the default model

You picked the Default model, for example by selecting the Default row in the `/model` picker or typing `/model default`. Claude Code refused the switch, so the session keeps its current model.

```text theme={null}
Can't switch to the default model: your organization's managed settings block it (claude-opus-4-6) in "deniedModels", and none of the models they allow can be used as the default instead. Ask your administrator to update "deniedModels" or "availableModels".
```

The wording after the colon names what blocked the switch:

* **`your organization's managed settings block it ... in "deniedModels"`**: a managed deny list blocks the model the Default option resolves to
* **`your organization allows only the models listed in "availableModels"`**: a managed [`availableModels`](/docs/en/model-config#restrict-model-selection) allowlist with [`availableModelsMatch`](/docs/en/settings-reference#availablemodelsmatch) set to `"exact"` leaves out the model the Default option resolves to
* **`Claude Code couldn't read your organization's managed settings to check which models they allow`**: the [managed settings](/docs/en/managed-settings) couldn't be read, and Claude Code refuses the switch rather than apply it unchecked

**What to do:**

* For the [`deniedModels`](/docs/en/settings-reference#deniedmodels) and `availableModels` wordings, run `/model` and pick a model your organization allows by name
* Ask your administrator to update the managed setting the message names
* For the `couldn't read` wording, restart Claude Code; if it keeps happening, ask your administrator to check the managed settings

If a session instead fails to start with a `Claude Code can't start` message under these managed settings, see [Managed settings block the default model](#managed-settings-block-the-default-model).

### Model switch was blocked by a PreModelSwitch hook

A [PreModelSwitch hook](/docs/en/hooks#premodelswitch) didn't approve the model switch you or a client requested, so the session keeps its current model. When the switch came from an [Agent SDK](/docs/en/agent-sdk/overview) host or [Remote Control](/docs/en/remote-control) rather than a command you typed, the message reads `Model switch blocked by a PreModelSwitch hook` without naming the target model.

```text theme={null}
Model switch to Opus 4.6 was blocked by a PreModelSwitch hook: Opus 4.6 is retired for this project. Use a newer model.
```

The reason after the colon says what refused the switch:

* **A reason a hook wrote**: a PreModelSwitch hook supplied that reason when it [denied the switch or asked for confirmation](/docs/en/hooks#premodelswitch-decision-control). Address what it asks, or pick a model your hooks allow.
* **`PreModelSwitch hook <name> did not respond before its timeout`**: a hook that doesn't answer before its [timeout](/docs/en/hooks#timeouts) blocks the switch. Fix the hanging command or raise that hook's `timeout`, then switch again.
* **`confirmation required, and this session cannot ask`**: a hook answered `ask` without a reason, and a control request has no way to show the confirmation prompt. A `/model` command in a [`-p` run](/docs/en/headless) reports the same condition with `(run /model interactively to confirm)` after the reason. Make the switch from an interactive session, or change the hook's decision for this model.
* **`so organization-managed PreModelSwitch hooks could not be checked`**: Claude Code before v2.1.323 refuses when it can't tell which PreModelSwitch hooks your [managed plugins](/docs/en/settings-reference#enabledplugins) deliver. The text before this phrase names what failed. To stop the refusal, update Claude Code. To also get a failed plugin's hooks running, fix the plugin or ask your admin. For details, start `claude --debug` in your shell and switch models, then read the [debug log](/docs/en/hooks#debug-hooks).
* **`a PreModelSwitch hook failed before answering`** or **`PreModelSwitch hooks were cancelled (the control stream closed) before answering`**: the hook run ended without a verdict, and Claude Code doesn't treat that as approval. Run `claude --debug` to see what failed, then switch again.

Before v2.1.260, the managed-plugin refusal read `plugin hooks could not be loaded, so PreModelSwitch hooks could not be checked; see the debug log`. Claude Code retried the plugin load once and then refused later switches in the session, even when your organization managed no plugins. Restart the session to run the plugin load again on those versions.

### Couldn't save it as your default

You picked a model to save as your default, for example with `/model <name>` or `Enter` in the `/model` picker, and Claude Code couldn't write the pick to your user settings file, `~/.claude/settings.json`. The switch itself applied, so the current session runs on the model you picked, but your default is unchanged and the next session starts on the old value.

```text theme={null}
Set model to Fable 5.1 for this session only · couldn't save it as your default: ~/.claude/settings.json can't be written (EROFS)
```

The reason after the file path says what failed:

* **`can't be written (<code>)`**: the write failed with the operating system error code in parentheses, such as `EROFS` when the file, or the file it links to, sits on a filesystem that refuses writes. Make the file writable and switch again. If another tool generates the file, set the `model` key in that tool instead; see [A change you made in Claude Code is lost in new sessions](/docs/en/settings#a-change-you-made-in-claude-code-is-lost-in-new-sessions).
* **`isn't valid JSON`**: the file on disk doesn't parse, and Claude Code leaves it untouched rather than overwrite content it can't read back. Fix the syntax error, then switch again; see [Fix a broken settings file](/docs/en/settings#fix-a-broken-settings-file).

A notice ending `couldn't confirm it was saved as your default (~/.claude/settings.json is still being written)` means the write hadn't finished after three seconds. It continues in the background, so the default may still be saved; check which model your next session starts on, or run `/model <name>` again.

Before v2.1.265, the notice said the model was `saved as your default for new sessions` even when the write failed.

### Advisor is less capable than the current main model

Your [advisor model](/docs/en/advisor#choose-an-advisor-model) ranks below your session's main model, so Claude Code keeps the selection but doesn't attach the advisor to the main model's requests.

```text theme={null}
Advisor set to Opus 4.8
Note: Opus 4.8 is less capable than the current main model (Sonnet 5.5), so the advisor will not activate. Choose a more capable advisor, or switch to a smaller main model.
```

Other messages report the same condition:

* In an interactive session, a notification reads `Advisor will not activate on the main model (advisor is less capable). Subagents may still use it and may use more tokens · /advisor`.
* When you launch with the `--advisor` flag in [non-interactive mode](/docs/en/headless), and the run isn't a [background session](/docs/en/agent-view), a warning goes to stderr and the run starts anyway. It reads `"<advisor>" cannot advise "<main model>" (the advisor must be at least as capable as the main model). The advisor will not be used for the main model.` An interactive session writes that warning only to the [debug log](#configuration-warnings).

**What to do:**

* Choose a higher-ranked advisor or a lower-ranked main model. [Choose an advisor model](/docs/en/advisor#choose-an-advisor-model) shows the ranking and lists the accepted advisors for each main model.
* Leave the advisor set if you want [subagents](/docs/en/sub-agents) whose model it can advise to keep using it

Before v2.1.287, Claude Code ranked several pairings differently. It showed this note for a Sonnet 5.5 advisor with an Opus 4.7 or Opus 4.8 main model, a pairing it now accepts. It also attached some advisors that now produce this note, such as an Opus 4.8 advisor with a Sonnet 5.5 main model.

### thinking.type.enabled is not supported for this model

Your Claude Code version is older than the minimum for the selected model. The CLI sent a thinking configuration the model no longer accepts.

```text theme={null}
API Error: 400 ... "thinking.type.enabled" is not supported for this model. Use "thinking.type.adaptive" and "output_config.effort" to control thinking behavior.
```

**What to do:**

* Run `claude update` and restart Claude Code. Opus 4.7 needs v2.1.111 or later. Opus 4.8 needs v2.1.154 or later. Sonnet 5 needs v2.1.197 or later. Opus 5 needs v2.1.219 or later. Opus 5.5 needs v2.1.280 or later. Sonnet 5.5 needs v2.1.284 or later
* On the [stable release channel](/docs/en/setup#configure-release-channel), updating doesn't move you past the newest stable release, which can still be older than these versions. Move to the latest channel, then update
* If you can't upgrade, run `/model` and select Opus 4.6 or Sonnet 4.6 instead
* If you hit this in the [Agent SDK](/docs/en/agent-sdk/overview), upgrade the SDK package instead. Opus 4.8 needs TypeScript SDK v0.3.154 or later and Python SDK v0.2.88 or later. Sonnet 5 needs TypeScript SDK v0.3.197 or later. Opus 5 needs TypeScript SDK v0.3.219 or later. Opus 5.5 needs TypeScript SDK v0.3.280 or later. Sonnet 5.5 needs TypeScript SDK v0.3.284 or later

### Effort isn't available with thinking turned off

You turned [extended thinking](/docs/en/model-config#extended-thinking) off and ran at an [effort level](/docs/en/model-config#adjust-effort-level) above `high`. The model doesn't accept that combination, so the API rejected the request.

```text theme={null}
API Error: Effort 'xhigh' isn't available with thinking turned off on this model · run /effort high to continue, or turn thinking back on (unset MAX_THINKING_TOKENS=0)
```

The hint after the `·` varies by session: in a non-interactive session it reads `use --effort high (or the effortLevel setting)`, and in a session the Claude Desktop app runs it reads `you can lower effort to High`.

**What to do:**

* [Lower the effort level](/docs/en/model-config#set-the-effort-level) to `high` or below.
* Turn thinking back on, for example by unsetting [`MAX_THINKING_TOKENS`](/docs/en/env-vars) or removing [`"alwaysThinkingEnabled": false`](/docs/en/settings-reference#alwaysthinkingenabled) from your settings.

Before v2.1.242, Claude Code showed the API's own message: `API Error: 400 output_config.effort 'xhigh' is not supported when thinking is disabled on this model. Use effort 'high' or below, or enable thinking.` Before v2.1.251, Claude Code sent the request at the effort level you set, so Opus 5 rejected every request above `high` with thinking turned off. Claude Code now sends effort `high` instead to models it knows reject the combination, such as Opus 5.

### Thinking budget exceeds output limit

The configured extended thinking budget exceeds the maximum response length, so there is no room left for the actual answer.

```text theme={null}
API Error: 400 ... max_tokens must be greater than thinking.budget_tokens
```

**What to do:**

* Raise [`CLAUDE_CODE_MAX_OUTPUT_TOKENS`](/docs/en/env-vars) above the thinking budget
* See the [`MAX_THINKING_TOKENS` variable](/docs/en/env-vars#variables) for how the budget interacts with output length

### Response exceeded the output token maximum

Claude's reply reached the largest number of output tokens the request allowed and was cut off there:

```text theme={null}
API Error: Claude's response exceeded the ... output token maximum. To configure this behavior, set the CLAUDE_CODE_MAX_OUTPUT_TOKENS environment variable.
API Error: Claude's response exceeded the 64000 output token maximum for a request sent without streaming. The CLAUDE_CODE_MAX_OUTPUT_TOKENS environment variable cannot raise this limit.
```

The form that names `a request sent without streaming` means a streaming request failed and Claude Code re-sent it without streaming, which limits the reply to 64,000 output tokens. Before v2.1.299, a reply cut off on such a re-sent request ended the turn without this message, as if the reply were complete.

**What to do:**

* If Claude wrote some text before the reply was cut off, reply `continue` in an interactive session to ask for the rest. That text stays in the conversation.
* If the message says to set `CLAUDE_CODE_MAX_OUTPUT_TOKENS`, see [`CLAUDE_CODE_MAX_OUTPUT_TOKENS`](/docs/en/env-vars) for how the value is capped and [Set environment variables](/docs/en/env-vars#set-environment-variables) for where to set it
* To keep each reply under the limit, ask Claude for the output in smaller pieces, such as one file or one section per reply

### Tool use or thinking block mismatch

The conversation history reached the API in an inconsistent state.

```text theme={null}
API Error: 400 due to tool use concurrency issues. Run /rewind to recover the conversation.
API Error: 400 orphaned tool_result in conversation history. Run /rewind to recover the conversation.
API Error: 400 duplicate tool_use ID in conversation history. Run /rewind to recover the conversation.
API Error: 400 ... unexpected `tool_use_id` found in `tool_result` blocks
API Error: 400 ... thinking blocks ... cannot be modified
```

All variants mean the same thing: the sequence of `tool_use`, `tool_result`, and `thinking` blocks in history no longer matches what the API expects.

**What to do:**

* If you are using Opus 4.7 or Opus 4.8, run `claude update` first. Versions before v2.1.156 can trigger this error during normal tool use, and `/rewind` doesn't clear it.
* Run `/rewind`, or press Esc twice, to step back to a checkpoint before the corrupted turn and continue from there. See [Checkpointing](/docs/en/checkpointing) for how checkpoints are created and restored.

### Invalid data in redacted_thinking block

The API refused the request with a 400 because it couldn't accept a `redacted_thinking` block that an earlier turn in the conversation history carries.

```text theme={null}
API Error: 400 ... Invalid `data` in `redacted_thinking` block
```

Claude Code leaves the conversation's earlier thinking out of the request and retries once, so the session continues without showing the error. Before v2.1.282, Claude Code kept the refused block, and every later turn failed with the same error.

**What to do:**

* If you're on v2.1.281 or earlier and every turn fails with this error, run `claude update` and resume the session
* If the error persists, run `/clear` to start a conversation that doesn't carry the block

### Unsupported tool content removed

When Claude Code connects directly to the Anthropic API and loads or previews a saved session, it removes tool content the Anthropic API doesn't accept and leaves this line where removed content sat between two thinking blocks:

```text theme={null}
[Unsupported tool content removed]
```

Such content reaches a session file when something other than the Anthropic API answered in the API's format, typically a third-party proxy set through [`ANTHROPIC_BASE_URL`](/docs/en/env-vars) that translates another provider's tool calls. Claude Code removes it only when the session connects directly to the Anthropic API, and loads the saved history as it is when the session runs through a proxy or on another provider. Before v2.1.246, Claude Code sent the tool use and its result back to the API, and every turn of the resumed session failed with a 400 error such as `messages.1.content.0.server_tool_use.name: Input should be 'web_search', 'web_fetch', ...`.

**What to do:**

* None needed when you see the placeholder line. The session continues without the removed content.
* If every turn of a resumed session fails with the 400 error instead, run `claude update` and resume the session again. Versions before v2.1.246 don't remove the content.

### role 'system' must precede an 'assistant' message

The API refused the request with a 400 because a system message sits at a position in the conversation it doesn't accept:

```text theme={null}
API Error: 400 messages.6: role 'system' must precede an 'assistant' message or end the array; ...
```

Claude Code sends some of its reminder and attachment text as system messages inside the conversation. When the API refuses one's position, Claude Code retries the request once with that text sent as ordinary user messages instead. The API's sibling placement wordings, such as `use the top-level 'system' parameter for the initial system prompt`, get the same recovery.

When the error does appear, the refused system message isn't one Claude Code can remove. That usually means a proxy or [LLM gateway](/docs/en/llm-gateway) between Claude Code and the API added a system message of its own.

**What to do:**

* If the error repeats on every turn behind a proxy or gateway configured through [`ANTHROPIC_BASE_URL`](/docs/en/env-vars), connect without the proxy to confirm the source, and report the error to whoever operates it
* Run `/clear` to start a fresh conversation. If the error returns there too, the cause is on the request path, not in the saved conversation.

Before v2.1.280, Claude Code didn't recognize this wording, so the error also appeared when the refused system message was one Claude Code itself sent, and every later turn of the conversation failed the same way.

### Invalid encrypted_content in search_result block

The API refused the request with a 400 because the conversation history holds hosted web-search content it can't decrypt. The wording names the field it can't read:

```text theme={null}
API Error: 400 ... Invalid `encrypted_content` in `search_result` block
API Error: 400 ... Invalid `encrypted_index` in `text` block
API Error: 400 ... Failed to decrypt web search result content
API Error: 400 ... Invalid `encrypted_stdout` in `encrypted_code_execution_result` block
```

Results from the API's hosted [web search tool](https://platform.claude.com/docs/en/agents-and-tools/tool-use/web-search-tool) carry encrypted fields that only the API can read. The `encrypted_stdout` wording names the output of a hosted code execution program that read such results, which the API encrypts as well. The API refuses a request that replays content it can't decrypt, such as content produced for a different organization.

Claude Code's own [WebSearch tool](/docs/en/tools-reference#websearch-tool-behavior) records search results as plain text, so these blocks usually reach a conversation through a proxy or [LLM gateway](/docs/en/llm-gateway) that ran hosted web search itself.

For the three web search wordings, Claude Code leaves the search calls, results, and citations out of what it sends and retries the request once, so the session continues without showing the error. The `encrypted_stdout` wording has no such recovery, so that message still reaches you. Before v2.1.282, Claude Code kept the refused web search blocks too, and every later turn and `/compact` failed the same way.

**What to do:**

* If you're on v2.1.281 or earlier and every turn fails with one of the web search wordings, run `claude update` and resume the session
* If the error persists, or the message names `encrypted_stdout`, run `/rewind` to step back to a checkpoint before the turn that added the content, or run `/clear` to start a conversation that doesn't carry it
* If you run Claude Code behind a proxy or gateway, report the error to whoever operates it

### Usage Policy refusal

The API declined to respond because content in the conversation triggered a [Usage Policy](https://www.anthropic.com/legal/aup) check.

If the message includes the line `` Details: `[reasoning_extraction]` ``, see [Safeguards flagged a request for Claude's reasoning](#safeguards-flagged-a-request-for-claudes-reasoning).

The message includes a Request ID and a Message ID you can quote to support if you believe the refusal is incorrect.

```text theme={null}
API Error: Opus 4.6 can't help with this. Start a new session to continue.

Send feedback with /feedback or learn more: https://www.anthropic.com/legal/aup
```

The message names the model that declined, or `Claude` when no model is recorded.

While the flagged content is still in the conversation, you can see the same refusal on your next message, including after you reopen the session with `--continue` or `--resume`. On [Amazon Bedrock](/docs/en/amazon-bedrock), [Google Cloud's Agent Platform](/docs/en/google-vertex-ai), and [Microsoft Foundry](/docs/en/microsoft-foundry), this message also covers requests the model's safety measures flagged as a cybersecurity topic. See [Safety measures flagged a cybersecurity topic](#safety-measures-flagged-a-cybersecurity-topic).

Before v2.1.219, the message read `Claude Code is unable to respond to this request, which appears to violate our Usage Policy (https://www.anthropic.com/legal/aup). Please double press esc to edit your last message or start a new session for Claude Code to assist with a different task.`

**What to do:**

* Press Esc twice or run `/rewind` to step back to a checkpoint before the turn that triggered the refusal, then rephrase or take a different approach. See [Checkpointing](/docs/en/checkpointing).
* If you can't identify which turn caused it, run `/clear` to start a fresh conversation in the same project. Your previous conversation is preserved on disk and remains available in `/resume`.
* In [non-interactive mode](/docs/en/headless) (`-p`), where rewind is unavailable, retry with a rephrased prompt in a new session without `--continue`. Policy checks vary by model, so switching to a different model with `--model` may also resolve the refusal in some cases.

### Safety measures flagged a cybersecurity topic

The model's safety measures flagged content in the conversation as a cybersecurity topic. The message names the model that flagged the request:

```text theme={null}
API Error: Opus 4.8's safeguards flagged this message. Our intentionally broad safeguards allow us to deliver more capabilities faster, but can sometimes flag legitimate cybersecurity work. Send feedback with /feedback or learn more: https://support.claude.com/en/articles/14604842-real-time-cyber-safeguards-on-claude
```

If the message includes one of these lines, see the section for that flag:

* `` Details: `[reasoning_extraction]` ``: [Safeguards flagged a request for Claude's reasoning](#safeguards-flagged-a-request-for-claudes-reasoning)
* `` Details: `[cryptanalysis]` ``: [Fallback for cryptanalysis flags](/docs/en/model-config#fallback-for-cryptanalysis-flags)

This message links to the [Cyber Verification Program](https://support.claude.com/en/articles/14604842-real-time-cyber-safeguards-on-claude), which grants access for legitimate cybersecurity work. Models with [automatic model fallback](/docs/en/model-config#automatic-model-fallback) print a different message; on Opus 5.5 and Sonnet 5.5 it opens with `<model>'s safeguards flagged this session`. That section also covers when Claude Code switches models instead.

On [Amazon Bedrock](/docs/en/amazon-bedrock), [Google Cloud's Agent Platform](/docs/en/google-vertex-ai), and [Microsoft Foundry](/docs/en/microsoft-foundry), a cybersecurity flag produces the [Usage Policy refusal](#usage-policy-refusal) message instead.

**What to do:**

* If your work requires this content, apply for access through the [Cyber Verification Program](https://support.claude.com/en/articles/14604842-real-time-cyber-safeguards-on-claude)
* If your request wasn't about a cybersecurity topic, run `/feedback` to report the false positive
* To keep working in the same session, press Esc twice or run `/rewind` to step back to a checkpoint before the turn that triggered the flag, then take a different approach. See [Checkpointing](/docs/en/checkpointing).

If the message you see is worded like one of these instead, it's the same flag on an earlier Claude Code version:

* From v2.1.219 through v2.1.296, the message could also include `Apply to the Cyber Verification Program to reduce these interruptions.` before its closing sentence
* From v2.1.203 through v2.1.218, the message read `<model> has safety measures that flagged this message for a cybersecurity topic. To learn about the Cyber Verification Program and apply for access, visit our help center:` followed by the same help-center link. In interactive sessions, it continued with `If you were not engaging in a cybersecurity topic, please send feedback via /feedback.`
* Before v2.1.203, it read `<model>'s safeguards flagged this message for a cybersecurity topic. If your work requires this access, you can apply for an exemption:` followed by an exemption form link

### Safeguards flagged a request for Claude's reasoning

The API declined the request because safeguards flagged it as asking the model to reproduce its internal reasoning in the response. The API names this [refusal category](https://platform.claude.com/docs/en/build-with-claude/refusals-and-fallback#refusal-response) `reasoning_extraction`, and the refusal message includes this line:

```text theme={null}
Details: `[reasoning_extraction]`
```

Before v2.1.234, refusal messages didn't include the `Details` line.

**What to do:**

* Remove or reword any instruction that asks Claude to write out its thinking or reasoning verbatim or in a fixed format, such as a `<thinking>` section, a scratchpad section, or a `reasoning` field in JSON output. The instruction can be in your prompt or in a customization that Claude Code loads with it, such as CLAUDE.md, a skill, a subagent prompt, an output style, or an MCP tool description.
* To check whether a customization is the trigger, run [`claude --safe-mode`](/docs/en/cli-reference#cli-flags) in your terminal to start a session with customizations disabled, then send the same prompt
* After you change a customization, start a new session
* To reword a prompt you already sent, see [Rewind and summarize](/docs/en/checkpointing#rewind-and-summarize)
* You can still ask Claude to explain its answer. Ask for a short explanation, the evidence behind a result, or a summary of the actions it took. To read summaries of Claude's thinking, see [`showThinkingSummaries`](/docs/en/settings-reference#showthinkingsummaries).
* For more examples, and what to do if a reworded request is still declined, see [Reasoning extraction](https://platform.claude.com/docs/en/build-with-claude/refusals-and-fallback/reference/categories#reasoning-extraction)

### Output blocked by content filtering policy

The API's output content filter stopped the response Claude was generating. The message text comes from the API:

```text theme={null}
API Error: Output blocked by content filtering policy
```

**What to do:**

* Rephrase your last message or take a different approach
* To step back to a checkpoint before the turn that triggered the block, press Esc twice or run `/rewind`. See [Checkpointing](/docs/en/checkpointing)

## Command-line errors

These errors come from the `claude` command line and its subcommands, from a command name you submit at the prompt, and from commands such as `/security-review` that gather context by running shell commands before their prompt runs. They also come from `/tui`, which relaunches the CLI.

### Conflict between `--bg` and `--print`

This message requires Claude Code v2.1.198 or later. You combined `--bg` with `-p` or `--print` in the same `claude` invocation. `--bg` starts a [background session](/docs/en/agent-view#from-your-shell) that you later attach to with `claude agents`, while `--print` runs [non-interactively](/docs/en/headless) and never starts the interactive session that `claude agents` attaches to. Before v2.1.198 this combination silently created a background job that could never be attached to.

```text theme={null}
--bg and --print conflict: --print never starts the interactive session that `claude agents` attaches to, so the job would be unattachable. The prompt is the positional — drop --print: `claude --bg '<task>'`.
```

**What to do:**

* Drop `-p` or `--print`. `--bg` takes the prompt as its positional argument, so `claude --bg "<task>"` is the complete command. See [Dispatch new agents from your shell](/docs/en/agent-view#from-your-shell).
* To run the prompt non-interactively and print the result instead of creating a background session, drop `--bg` and run `claude -p "<task>"`

### Couldn't tell whether `--bg` is a flag or text

You ran `claude` with `--bg` or `--background` at a position where Claude Code couldn't tell whether you meant it as the background flag or as text. The command started nothing, printed this line, and exited with code 1:

```text theme={null}
Couldn't tell whether --bg is a flag or text here, so nothing was started. To start a background session put it first: claude --bg <prompt>
```

If you typed `--background`, the line names `--background` instead.

**What to do:**

* To start a [background session](/docs/en/agent-view#from-your-shell), run the command again in your shell with the flag first: `claude --bg --name nightly-audit "<task>"`

### Conflict between a system prompt flag and its file form

You passed [`--append-subagent-system-prompt`](/docs/en/cli-reference#cli-flags) together with `--append-subagent-system-prompt-file` in one `claude` invocation, so `claude` exits with code 1 instead of starting the session:

```text theme={null}
Error: Cannot use both --append-subagent-system-prompt and --append-subagent-system-prompt-file. Please use only one.
```

Before v2.1.283, `claude` exited the same way when you passed `--system-prompt` with `--system-prompt-file`, or `--append-system-prompt` with `--append-system-prompt-file`, because those pairs conflicted instead of [combining](/docs/en/cli-reference#system-prompt-flags). On those versions the message names the pair you combined.

**What to do:**

* Keep one form of the flag and drop the other. To combine a fixed prompt file with per-run text, merge the text into the file before launching instead of passing both flags

### Invalid `--agents` configuration

The value you passed to `--agents` is invalid, so `claude` exits with code 1 instead of starting the session. When you pass `--safe-mode` or set [`CLAUDE_CODE_SAFE_MODE`](/docs/en/env-vars#variables), Claude Code ignores `--agents` entirely. With `--resume` or `--continue`, an inline JSON value isn't checked and the session starts; a value read from a file is checked on every launch. Before v2.1.242, Claude Code started the session anyway.

```text theme={null}
Error: Invalid --agents configuration:
<what failed>
```

What follows the first line depends on how the value failed. Claude Code runs these checks in order and stops at the first one that fails. If your value has two kinds of problem, you see the second only after you fix the first:

1. When the value begins with `{` but doesn't parse as JSON, or the contents of an `--agents` file don't parse, Claude Code prints one `invalid JSON:` line carrying the JSON parser's own message
2. When it parses but an agent definition doesn't match the schema for [CLI-defined subagents](/docs/en/sub-agents#choose-the-subagent-scope), Claude Code prints one line per problem
3. When an agent name starts with `-`, Claude Code prints `<name>: agent names must not start with '-'`

When there are more than 20 problem lines, Claude Code prints the first 20 and replaces the rest with `…and N more`.

With `--print`, `--agents` also accepts [the path to a JSON file](/docs/en/sub-agents#choose-the-subagent-scope) in place of the inline object. Before v2.1.281, `--agents` accepted only inline JSON and treated a file path as invalid JSON. The file form has refusals of its own, printed in place of this message, including these:

* **`Error: --agents takes a JSON object, or a file path only with --print (-p)`**: Claude Code read the value as a file path in an interactive session. Pass the definitions as inline JSON, or add `-p` to read them from a file.
* **`Error: --agents file not found: <path>`**: no file exists at that path. A value that doesn't begin with `{` and isn't valid JSON is read as a path, so inline JSON that your shell mangled can fail this way too. Check the path or the quoting and run the command again.

**What to do:**

* Fix each problem the message lists, then run the command again. See [the fields a CLI-defined subagent takes](/docs/en/sub-agents#choose-the-subagent-scope).

### Cloud sessions cannot be created from a `--restricted` session

When you start a session with [`--restricted`](/docs/en/cli-reference#cli-flags), Claude Code refuses to create [cloud sessions](/docs/en/claude-code-on-the-web#from-terminal-to-cloud) from it, because the new session would run outside the restricted process and wouldn't enforce restricted mode. Claude Code refuses on the client, before contacting the server, so no cloud session is created:

```text theme={null}
Cloud sessions cannot be created from a --restricted session: they would not enforce it.
```

**What to do:**

* Run the task locally in the restricted session
* If you control how the session was launched, start a new `claude` session without `--restricted` and create the cloud session from there

Before v2.1.248, Claude Code had no `--restricted` flag; earlier versions reject the flag itself with an unknown-option error.

### Cloud sessions are disabled by your organization's policy

Your organization's `allow_remote_sessions` policy is off, so [cloud sessions](/docs/en/claude-code-on-the-web) and the commands that use them aren't available:

```text theme={null}
Cloud sessions are disabled by your organization's policy. Contact your organization admin to enable them.
```

The message appears when you [create a cloud session from the terminal](/docs/en/claude-code-on-the-web#from-terminal-to-cloud) and when you submit a command that needs cloud sessions, such as `/teleport`, `/remote-env`, or `/web-setup`. Before v2.1.268, submitting one of those commands returned [`Unknown command`](#unknown-command) instead.

If your organization has the [HIPAA configuration](/docs/en/hipaa-setup) applied, see [Cloud sessions and Remote Control under the HIPAA configuration](/docs/en/hipaa-setup#cloud-sessions-and-remote-control-under-the-hipaa-configuration). If the message instead names a credential this session is using and ends with `Cloud sessions use your claude.ai login.`, see [Cloud sessions use your claude.ai login](#cloud-sessions-use-your-claude-ai-login). If Claude Code couldn't load your organization's policy at all, you see [a different message](#couldnt-verify-your-organizations-policy-for-cloud-sessions) instead.

**What to do:**

* Keep working in a local session

### Cloud sessions use your claude.ai login

When the [policy denial](#cloud-sessions-are-disabled-by-your-organizations-policy) names a credential this session is using and ends with this sentence, Claude Code checked the cloud-session policy of the organization that issued that credential. That organization can differ from the one your claude.ai login belongs to:

```text theme={null}
Cloud sessions are disabled by your organization's policy. This session is using ANTHROPIC_API_KEY, so Claude Code checked the policy for the organization that key belongs to. Cloud sessions use your claude.ai login.
```

The last sentence means that cloud sessions run on your claude.ai login rather than on that credential. This form appears when you start, resume, or message a cloud session from your shell, such as with `--cloud` or `--teleport`. Before v2.1.296, Claude Code printed the form that tells you to contact your organization admin in this case too.

### Couldn't verify your organization's policy for cloud sessions

These messages mean Claude Code couldn't load your organization's policy for [cloud sessions](/docs/en/claude-code-on-the-web). While the policy request hasn't finished, the message is:

```text theme={null}
Couldn't verify your organization's policy for cloud sessions. Check your network connection and try again.
```

Inside a session, a command that needs cloud sessions, such as `/teleport` or `/web-setup`, gives this message too. It does so even where your shell would print a `Cloud sessions aren't available:` form, and its second sentence reads `Check your network connection, then restart Claude Code and try again.`

Once the policy request has failed, the message says what failed. This applies when you start, resume, or message a cloud session from your shell with a flag such as `--cloud` or `--teleport`. With no route to the API, it reads:

```text theme={null}
Cloud sessions aren't available: couldn't reach api.anthropic.com to load your organization's policy. Check your network or proxy.
```

Other failures follow the same opening with their own cause, such as a proxy that refused the request with HTTP 403, a server error, or credentials the API didn't accept. When the API didn't accept a credential that this session uses in place of your claude.ai login, such as an `ANTHROPIC_API_KEY` environment variable, the message can also name it and say to unset it:

```text theme={null}
Cloud sessions aren't available: api.anthropic.com didn't accept this session's credentials when Claude Code asked for your organization's policy. Cloud sessions use your claude.ai login. ANTHROPIC_API_KEY is set, so this session is using API-key auth — unset it (or run in a shell without it) to use cloud sessions.
```

Before v2.1.296, these failures printed the `Couldn't verify` message too.

**What to do:**

* For the `Couldn't verify` message, check your network connection and try again. Inside a session, restart Claude Code first
* For a `Cloud sessions aren't available:` message, do what its cause calls for, such as checking your proxy or unsetting the credential it names, then run the command again

### Nothing was stashed because a folder replaced a tracked file

This message means a folder in your checkout now sits where a git-tracked file or link used to be. It appears after you choose the stash option while pulling a [cloud session](/docs/en/claude-code-on-the-web#from-cloud-to-terminal) into your terminal, for example with `claude --teleport` or `/teleport`. Stashing that state could delete the files inside the folder, so Claude Code refuses the stash and leaves your checkout and index unchanged:

```text wrap theme={null}
Error: Nothing was stashed: "f" is now a folder in place of a tracked file or link, and stashing could delete what's in it for good. Commit the change or move the folder somewhere else, then try again.
```

**What to do:**

* Commit the change or move the folder somewhere else, as the message says, then run the teleport again

### The `--json-schema` value is not a valid JSON Schema

The schema you passed to [`--json-schema`](/docs/en/cli-reference#cli-flags) in [non-interactive mode](/docs/en/headless#get-structured-output) failed JSON Schema compilation, so `claude` exits with code 1 instead of running the prompt. Before v2.1.205, an invalid schema produced unstructured output with no error, and any schema that used the `format` keyword was treated as invalid.

```text theme={null}
Error: --json-schema is not a valid JSON Schema: data/type must be equal to one of the allowed values
```

The text after the second colon is the validator's diagnostic and names the keyword or location that failed. Schemas that use the `format` keyword, such as `"format": "email"`, are valid: Claude Code accepts `format` as an annotation and doesn't enforce it.

Claude Code runs two checks before schema compilation: it rejects a value that isn't parseable JSON with `Error: --json-schema is not valid JSON`, and valid JSON that isn't an object with `Error: --json-schema must be a JSON object`.

**What to do:**

* Fix the part of the schema the diagnostic names, then rerun the command
* See [Get structured output](/docs/en/headless#get-structured-output) for a working schema and command

### Settings file exceeds the 2MiB limit

The file you passed to [`--settings`](/docs/en/cli-reference#cli-flags) is larger than 2 MiB, so `claude` exits with code 1 at startup instead of loading it. Before v2.1.214, Claude Code read the file with no size check, and a multi-gigabyte file or a device file such as `/dev/zero` grew memory without bound.

```text theme={null}
Error: Settings file exceeds the 2MiB limit: /path/to/settings.json
```

Claude Code rejects a `--settings` path that isn't a regular file the same way: a device, FIFO, or socket reports `Error: Cannot use settings file (Not a regular file (device, FIFO, or socket))` followed by the path, and a directory reports an `EISDIR` reason.

**What to do:**

* Point `--settings` at a regular JSON settings file under 2 MiB. See [Settings](/docs/en/settings) for the format.

### Configuration error in \~/.claude.json

Claude Code couldn't parse `~/.claude.json`, the file that contains your account details, MCP servers, and per-project state. A [non-interactive](/docs/en/headless) start such as `claude -p` exits with code 1 by default. On v2.1.348 or later, `claude -p` can restore a backup and keep running if you set [`CLAUDE_CODE_RESTORE_CONFIG_FROM_BACKUP`](/docs/en/env-vars).

When Claude Code finds a [backup](/docs/en/claude-directory#cleaned-up-automatically), the output names it and prints a `cp` line that copies it back:

```text wrap theme={null}
Claude configuration file at /home/user/.claude.json is corrupted: <JSON parser's message>
The corrupted file has been backed up to: /home/user/.claude/backups/.claude.json.corrupted.1793664000000
A backup file exists at: /home/user/.claude/backups/.claude.json.backup.1793660400000
You can manually restore it by running: cp -f "/home/user/.claude/backups/.claude.json.backup.1793660400000" "/home/user/.claude.json"

Configuration error in /home/user/.claude.json: <JSON parser's message>
```

**What to do:**

* **The output has a `cp` line**: run that line in your terminal. On Windows, run it in PowerShell.
* **The output has no `cp` line, or the error returns after you run it**: if `~/.claude.json` still has your configuration, fix its JSON. If you can't, copy another `.claude.json.backup.<timestamp>` file from [`~/.claude/backups/`](/docs/en/claude-directory#cleaned-up-automatically) over it if there is one, or rename it. With no file at `~/.claude.json`, Claude Code starts with default settings and none of what the file held.
* **`~/.claude.json` no longer has your configuration**: find a `.claude.json.corrupted.<timestamp>` file that still has it, in [`~/.claude/backups/`](/docs/en/claude-directory#cleaned-up-automatically) or your home directory. Fix its JSON, then copy it over `~/.claude.json`. If you can't find or fix one, try the same steps with a `.claude.json.backup.<timestamp>` file that has your configuration. If none does, rename `~/.claude.json` and add your MCP servers again with [`claude mcp add`](/docs/en/mcp#installing-mcp-servers).

### Claude configuration file was empty and no backup holds anything

This message at startup means the file it names was blank and none of the file's [`.backup` copies](/docs/en/claude-directory#cleaned-up-automatically) holds anything. Claude Code started with defaults for what that file holds. Your `settings.json` files and `.mcp.json` are separate files.

```text wrap theme={null}
Claude configuration file at /home/user/.claude.json was empty and no backup holds anything: starting with defaults.
```

**What to do:**

* Set up again what you had configured in that file. For example, add your `user` and `local` scope [MCP servers](/docs/en/mcp#mcp-installation-scopes) with `claude mcp add` from your terminal.
* Sign in again if Claude Code asks you to

Before v2.1.318, Claude Code reported a blank file with no backup as [corrupted](#configuration-error-in-claude-json).

### The current directory no longer exists

You started `claude` from a directory that was deleted or moved after your shell entered it, for example a worktree or temp directory another shell removed. Claude Code can't read its working directory, so it exits with code 1 before starting the session, in interactive and [non-interactive](/docs/en/headless) mode alike. Before v2.1.239, Claude Code crashed with minified bundle source and a raw `ENOENT ... uv_cwd` stack on stderr instead of this message.

```text theme={null}
The current directory no longer exists (it was deleted or moved). Start Claude Code from an existing directory.
error: The current working directory was deleted, so that command didn't work
```

The cause and the fix are the same for both forms.

When Claude Code can't read the working directory for a different reason, such as a permissions change, the message names the error code instead: `Can't read the current directory (EACCES). Start Claude Code from a different directory.`

On macOS, `EPERM` for a directory in `~/Desktop`, `~/Documents`, `~/Downloads`, or iCloud Drive usually means macOS is blocking your terminal app from that folder. Other commands that read that folder fail the same way: `ls` there reports `Operation not permitted`, even with `sudo`.

**What to do:**

* Change to a directory that exists, such as your home or project directory, then run `claude` again
* If the directory was recreated at the same path, your shell still holds the deleted one. Run `cd "$PWD"` or leave and re-enter the directory, then run `claude` again
* For `EPERM` on macOS, quit your terminal app with Cmd+Q, open it again, return to that folder, and run `claude`. If `ls` in that folder still fails, open **System Settings > Privacy & Security > Files and Folders**, turn on the folder for your terminal app, then reopen the terminal

### Temp directory refused or cannot be created

On macOS and Linux, Claude Code creates a private temp directory at startup, `claude-<uid>` under the system temp directory or the [`CLAUDE_CODE_TMPDIR`](/docs/en/env-vars) override. When the directory can't be created, or an entry already at that path fails the safety checks, Claude Code prints the failure to stderr and exits with code 1 rather than start the session:

```text wrap theme={null}
Claude Code's temporary directory /tmp/claude-501 could not be created: the volume holding /tmp is full (ENOSPC). Free space on that volume, or set CLAUDE_CODE_TMPDIR to a directory on another one, then try again.

Temp directory /tmp/claude-501 is not a directory (may be an attacker-planted symlink). Refusing to use it. Set CLAUDE_CODE_TMPDIR to a directory you control, or ask an administrator to remove it.

Temp directory /tmp/claude-501 is owned by uid 502, expected 501. Refusing to use it — another user may have pre-created it. Set CLAUDE_CODE_TMPDIR to a directory you control, or ask an administrator to remove it.

Temp directory /tmp/claude-501 is not readable (its mode may have been altered, or a path component denies search). Refusing to use it — restore its permissions (chmod 0700) or remove it. Set CLAUDE_CODE_TMPDIR to a directory you control, or ask an administrator to remove it.
```

**What to do:**

* For `could not be created` followed by `is full (ENOSPC)`, free disk space on the volume the message names. When it says `your disk quota on the volume holding /tmp is used up (EDQUOT)` instead, delete your own files on that volume that you no longer need
* For `is not a directory`, remove the symlink that the error names, not its target, and start Claude Code again
* For `is not readable`, run `chmod 0700` on the named directory, or remove it and start again
* For `owned by uid`, or in any of these cases, set [`CLAUDE_CODE_TMPDIR`](/docs/en/env-vars) to a directory you control and start Claude Code again, leaving the refused path alone

Before v2.1.309, Claude Code printed only the operating system's error text when the volume was full or your quota was used up. An example is `ENOSPC: no space left on device, mkdir '/tmp/claude-501'`, and the same steps apply.

### Claude Code could not save because the disk is full

This line on stderr after a [`claude -p`](/docs/en/headless) run means the disk is full or your disk quota is used up, so Claude Code couldn't save everything from the run:

```text wrap theme={null}
Error: Claude Code could not save all of this session's transcript under /Users/you/.claude because the disk is full (ENOSPC). If you resume this session, part of the conversation may be missing. Free up space on that disk before the next run.
```

The run exits with code 1 when the output format is text or `json`, or when the message names `output sent to a file`. Other `stream-json` runs keep their usual exit code.

**What to do:**

* **`the disk is full (ENOSPC)`**: before your next run, free up space on the disk that holds your output file or the path in the message
* **`your disk quota is used up (EDQUOT)`**: before your next run, free up space or ask for a larger quota

### Directory couldn't be resolved to a real location

You ran `/add-dir` for a subdirectory of your working directory, and Claude Code couldn't resolve the directory to its real location.

You already have file access to a subdirectory of the working directory, so `/add-dir` only loads its skills, commands, and agents. Before loading them, Claude Code checks that the directory's real location, with any symlinks resolved, is inside the working directory. When Claude Code can't resolve that location, it loads nothing and shows this message:

```text theme={null}
packages/app couldn't be resolved to a real location, so its skills, commands, and agents weren't loaded. Check that it is a directory inside the working directory and try again.
```

**What to do:**

* Check that the path names a real directory inside the working directory, then run `/add-dir` again
* The message doesn't change your file access; it only reports that the directory's `.claude/` content wasn't loaded

Before v2.1.261, this message also appeared for every `/add-dir <subdirectory>` when the working directory was on a `/net/<host>` automount, where Claude Code declines to resolve paths by design; the directory was fine and retrying couldn't help.

### Workspace not trusted when starting Remote Control

> [!NOTE]
>
> If `claude ultrareview` printed `Error: Workspace not trusted`, see [Workspace not trusted when running claude ultrareview](#workspace-not-trusted-when-running-claude-ultrareview) instead.

You started [Remote Control](/docs/en/remote-control) server mode with `claude remote-control` or its `claude rc` alias in a directory you haven't trusted, and the command couldn't ask you whether to trust it. For example, the command's standard input or standard output isn't a terminal because one of them is redirected or piped. The command exits with code 1:

```text theme={null}
Error: Workspace not trusted. Please run `claude` in /Users/you/project first to review and accept the workspace trust dialog.
```

Two variants that also begin with `Error: Workspace not trusted.` appear in a terminal too small to show what trusting the directory turns on, or one that didn't report its size. Enlarge the window or switch to a normal terminal window, then run `claude rc` again.

In your home directory the message is different, because the workspace trust dialog never saves trust for the home directory, so accepting it there can't satisfy this check. Before v2.1.214, the home directory showed the message above, whose advice can't succeed there.

```text theme={null}
Error: Workspace not trusted. /Users/you is your home directory, and for security home-directory trust is never saved, so running `claude` here first won't help. Run `claude rc` from a project directory instead (run `claude` there once to accept the trust dialog).
```

If you answer `n` or press Enter at the [`Trust <directory>?` question](/docs/en/remote-control#requirements), the command prints a `Remote Control did not start` message that names the directory and exits with code 1. Run `claude rc` again to answer `y`.

**What to do:**

* Trust the directory from a terminal first: run `claude` there and accept the [workspace trust dialog](/docs/en/permissions#project-allow-rules-and-workspace-trust), then run your original command again
* In your home directory, change to a project directory and start Remote Control there

Before v2.1.284, the command never asked, even in a terminal.

### Workspace not trusted when running claude ultrareview

In a folder you haven't trusted, when [`claude ultrareview`](/docs/en/ultrareview#trust-the-folder-before-the-review-runs) can't ask whether you trust it, the run exits with code 1 before the review starts:

```text theme={null}
Error: Workspace not trusted. Please run `claude` in /Users/you/project first to review and accept the workspace trust dialog. Or, in a script or CI job, pass `--trust-workspace` to trust the folder for this run only.
```

For example, the subcommand can't ask when its standard input or standard output isn't a terminal. Sending the output to a file, as in `claude ultrareview --json > findings.json`, means standard output isn't a terminal.

**What to do:**

* In a script or CI job, append `--trust-workspace` to trust the folder for that run: `claude ultrareview --trust-workspace`. Append it only for code you trust, because git and Claude Code can then run programs named in the folder's git configuration and project settings. For a pull request whose code you don't trust, [run the review from a branch you trust](/docs/en/ultrareview#trust-the-folder-before-the-review-runs).
* On your own machine, run `claude` in that folder and accept the [workspace trust dialog](/docs/en/permissions#project-allow-rules-and-workspace-trust), then run your original command again

In a session, `/ultrareview` and `/code-review ultra` can stop with `Ultrareview did not start: "<folder>" is not trusted, and this session started without asking whether you trust it`. Start `claude` in that folder without [`IS_DEMO`](/docs/en/env-vars#variables) set, accept the workspace trust dialog, and run the command in the new session.

Each of these messages from `claude ultrareview` means that no review started and the exit code is 1:

* **`Error: Workspace not trusted. This terminal ...`**: the terminal reported no row and column count, or can't fit the trust question and its warnings. Enlarge it or use a terminal that reports its size, then run `claude ultrareview` again. Outside your home directory, you can also run `claude` in that folder once and accept the trust dialog, so later runs there don't ask.
* **`Error: Workspace not trusted. <folder> is your home directory`**: because trust for your home directory is never saved, running `claude` there first can't help. Run `claude ultrareview` from a project directory instead, after running `claude` there once to accept the trust dialog, or append `--trust-workspace`.
* **`No answer in time.` followed by `Error: Workspace not trusted`**: the `Trust <folder>? [y/N]` question went unanswered for 5 minutes. Run `claude ultrareview` again and answer it.
* **`Ultrareview did not start: <folder> is not trusted`**: you declined at the `Trust <folder>? [y/N]` question, for example by answering `n` or pressing Enter. To start the review, run `claude ultrareview` again and answer `y`.
* **``Ultrareview did not start: `--trust-workspace` takes no value``**: something other than a flag follows `--trust-workspace`, such as a PR number or `false`. If you don't trust the folder, leave the flag out. To trust it for this run, put the PR number or base branch before the flag: `claude ultrareview 1234 --trust-workspace`.

Before v2.1.309, `claude ultrareview` didn't accept `--trust-workspace`.

### Remote Control did not start because a question got no answer

This message means [`claude remote-control`](/docs/en/remote-control) asked the first-run question quoted in the message and got no answer:

```text theme={null}
Remote Control did not start: "Enable Remote Control?" got no answer. Run `claude remote-control` at a terminal and answer y once; it won't ask again.
Remote Control did not start: "Choose [1/2] (default: 1):" got no answer. You can run `claude remote-control` and choose, or pass --spawn=same-dir or --spawn=worktree.
```

**What to do:**

* **`Enable Remote Control?`**: in a script or a service, standard input ends before anyone can answer. Run `claude remote-control` once in a terminal, as the user your script or service runs as, and answer `y`.
* **`Choose [1/2] (default: 1):`**: run `claude remote-control` again and [choose a spawn mode](/docs/en/remote-control#set-the-default-spawn-mode-for-a-project), or pass [`--spawn=same-dir` or `--spawn=worktree`](/docs/en/remote-control#start-a-remote-control-session) to skip the question

### Not carried over to the sessions Remote Control starts

You started [Remote Control](/docs/en/remote-control) with a global `claude` flag before the `remote-control` verb, one that would restrict or configure the sessions Remote Control starts, such as `--settings`, `--setting-sources`, `--permission-mode`, `--disallowed-tools`, or `--mcp-config`. A flag placed before the verb never reaches those sessions. Claude Code refuses to start instead, naming the flag:

```text theme={null}
Error: `--settings` before `remote-control` is not carried over to the sessions Remote Control starts, so Remote Control refuses to start rather than drop it — remove it, and give Remote Control's own options after the verb (see `claude remote-control --help`). Pass settings with `claude remote-control --settings <file>`.
```

Claude Code doesn't refuse global flags that are harmless to drop, such as `--verbose`, `--model`, or a wrapper-injected `--session-id` or `--plugin-dir`: it ignores them and Remote Control starts.

Claude Code also refuses to start for a global flag it doesn't yet recognize as harmless, so a flag added in a newer release can appear in this message until a later release marks it harmless.

**What to do:**

* Remove the flag from before the verb and pass [Remote Control's own options](/docs/en/remote-control#start-a-remote-control-session) after it; `claude remote-control --help` lists them

Before v2.1.248, `claude remote-control` didn't accept its own flags when a global flag came first, and the command failed with an `unknown option` error.

### Remote Control did not start because of the `--settings` file

The file you passed to [`claude remote-control --settings`](/docs/en/remote-control#start-a-remote-control-session) has a problem:

```text theme={null}
Error: Remote Control did not start, because sessions would skip part or all of the --settings file ./rc-settings.json: Invalid or malformed JSON
```

**What to do:**

* Fix the problem the message names, then run your `claude remote-control` command again

### The settings file has changed since Remote Control started

This message in the terminal running `claude remote-control` means that sessions won't start from the file you passed to [`--settings`](/docs/en/remote-control#start-a-remote-control-session) as it is now:

```text theme={null}
Session failed: Error: The settings file /path/to/settings.json has changed since Remote Control started, so this session did not start. Restart `claude remote-control` to use it as it is now.
```

**What to do:**

* To use the file as it is now, stop `claude remote-control` and run the same command again. To bring back the sessions it was serving, see [Resume sessions after stopping the server](/docs/en/remote-control#resume-sessions-after-stopping-the-server).
* To keep the settings Remote Control started with, put the file's contents back as they were, then run the command again if `claude remote-control` has exited

### `--sandbox` or `--no-sandbox` is not supported by claude remote-control

This error means the command that starts your [Remote Control](/docs/en/remote-control) server passes `--sandbox` or `--no-sandbox` after `remote-control`, and `claude remote-control` accepts neither flag. The server exits with code 1 instead of starting:

```text theme={null}
Error: --sandbox is not supported by claude remote-control. The flag had no effect and was removed. To sandbox sessions, set sandbox.enabled to true in settings.
Error: --no-sandbox is not supported by claude remote-control. The flag had no effect and was removed. Remove it from the command.
```

**What to do:**

* Remove the flag from the command, including in a script or service definition that starts the server for you, then run it again
* To sandbox the sessions the server starts, turn on [sandboxing](/docs/en/sandboxing) by setting [`sandbox.enabled`](/docs/en/settings-reference#sandbox-enabled) to `true` in a [settings file](/docs/en/settings#where-settings-live)

Both flags were removed from `claude remote-control` in v2.1.300, so a command written for an earlier version can still carry one.

### claude import is not yet available in this build

You ran [`claude import`](/docs/en/cli-reference#cli-commands), and Claude Code found the import flow turned off, so the command exits with code 1 instead of starting the import. Before v2.1.222, a build with the import flow off treated `import` as a prompt and started an interactive session instead of printing this message.

```text theme={null}
`claude import` is not yet available in this build. Run `claude` and use /mcp or edit ~/.claude/settings.json directly.
```

Claude Code turns `claude import` on through a feature flag it fetches from Anthropic and caches on disk. This message means the cached value is off. The cause is usually one of the following:

* You haven't started a session since installing, so Claude Code hasn't fetched the flag yet. The first `claude import` can print this even when the feature is available to you.
* You use Claude Code through Amazon Bedrock, Google Cloud's Agent Platform, Microsoft Foundry, or Claude Platform on AWS, or through a [Claude apps gateway](/docs/en/claude-apps-gateway#availability-and-limitations). Claude Code doesn't fetch feature flags in these sessions, so `claude import` stays unavailable.
* You set `DISABLE_TELEMETRY`, `DO_NOT_TRACK`, [`CLAUDE_CODE_DISABLE_FEATURE_FLAGS`](/docs/en/env-vars#variables), `DISABLE_GROWTHBOOK`, or [`CLAUDE_CODE_DISABLE_NONESSENTIAL_TRAFFIC`](/docs/en/env-vars), which turn off feature-flag fetching, so `claude import` stays unavailable.

**What to do:**

* On a fresh installation, start `claude`, wait for the session to load, exit, and run `claude import` again
* Where feature-flag fetching stays off, set the configuration up yourself: add MCP servers with [`claude mcp add`](/docs/en/mcp#installing-mcp-servers), and create the [`CLAUDE.md` files](/docs/en/memory#how-claude-md-files-load), [skills and commands](/docs/en/skills#where-skills-live), and [subagents](/docs/en/sub-agents#choose-the-subagent-scope) you want to carry over. The message also names `~/.claude/settings.json`. Of the configuration `claude import` carries, that file holds only the [permission mode](/docs/en/settings-reference#permission-settings); Claude Code doesn't read MCP servers from it.

### Could not read Claude Code config

You ran [`claude import`](/docs/en/cli-reference#cli-commands) while Claude Code couldn't parse `~/.claude.json`, the file where it stores your account details and per-project state. The subcommand reads that file to check availability but doesn't show the recovery dialog the interactive session shows, so it exits with code 1. Before v2.1.222, `claude import` with an unreadable config file started an interactive session, whose recovery dialog handled the file.

```text theme={null}
Could not read Claude Code config — run `claude` with no arguments to recover it.
```

**What to do:**

* Run `claude` with no arguments. Claude Code detects the invalid file and offers to reset it. Then run `claude import` again.
* To keep manual edits you've made, fix the JSON syntax in `~/.claude.json` in an editor instead, then rerun `claude import`

### Could not import a server from Claude Desktop

Claude Code couldn't add one of the servers you selected in `claude mcp add-from-claude-desktop`. The command still imports the other selected servers and prints one line per server it couldn't add. Before v2.1.205, the first server that failed stopped the import.

```text theme={null}
Could not import my server: Invalid name my server. Names can only contain letters, numbers, hyphens, and underscores.
```

The text after the server name is the reason. The most common one is the name check: Claude Desktop allows characters in server names, such as spaces and periods, that `claude mcp` restricts to letters, numbers, hyphens, and underscores. Other reasons include a server configuration that fails validation and a server blocked by your organization's [MCP policy](/docs/en/managed-mcp).

**What to do:**

* Rename the server in `claude_desktop_config.json` to use only letters, numbers, hyphens, and underscores, then run `claude mcp add-from-claude-desktop` again
* Add that server directly with `claude mcp add` or `claude mcp add-json` under a valid name. See [Import MCP servers from Claude Desktop](/docs/en/mcp#import-mcp-servers-from-claude-desktop).

### Cannot add MCP server to the managed scope

You ran `claude mcp add` or `claude mcp add-json` with `--scope managed`. That scope holds the servers your organization provides through the [`managedMcpServers`](/docs/en/settings-reference#managedmcpservers) managed setting. Claude Code reads them from managed settings only, so the command can't write a server to that scope.

```text theme={null}
Cannot add MCP server to scope: managed
```

**What to do:**

* Add the server to a scope you can write: `local`, `user`, or `project`. Without `--scope`, the command uses `local`. See [MCP installation scopes](/docs/en/mcp#mcp-installation-scopes)
* To provide the server to every user in your organization, add it to [`managedMcpServers`](/docs/en/settings-reference#managedmcpservers) in the managed settings you deploy

### Cannot add MCP server when managed settings allow only plugin servers

You ran `claude mcp add` or `claude mcp add-json` while your organization's managed settings set [`strictPluginOnlyCustomization`](/docs/en/settings-reference#strictpluginonlycustomization) to `true` or to a list that includes `mcp`. With that setting, Claude Code doesn't load MCP servers from `~/.claude.json` or `.mcp.json`, so the command exits with code 1 instead of saving a server that would never load:

```text theme={null}
Cannot add MCP server: your organization's managed settings allow only MCP servers that plugins provide. Install a plugin that provides this server, or ask your administrator to make it available.
```

`claude mcp add-from-claude-desktop` reports each server you select as not imported, with this message as the reason. [`/import`](/docs/en/commands#all-commands) reports this message for each MCP server it tries to add and still imports the other items it found.

Before v2.1.284, these commands saved the server and reported success, and the server never loaded.

**What to do:**

* Install a [plugin](/docs/en/plugins/install) that provides the server
* Ask your administrator to distribute the server in a [plugin](/docs/en/plugins/org), or to provide it through [`managedMcpServers`](/docs/en/settings-reference#managedmcpservers) if it's a remote HTTP or SSE server

### Can't read .mcp.json

A command that reads the project's [`.mcp.json`](/docs/en/mcp#project-scope), such as `claude mcp add` or `claude mcp add-json` with `--scope project`, or `claude mcp remove`, found that the file in your current directory isn't a regular file or is larger than 2 MiB, so it exits with this error instead of reading the file.

```text theme={null}
Can't read .mcp.json: it isn't a regular file or is larger than 2097152 bytes. Fix or remove it, then run the command again.
```

Before v2.1.257, a FIFO at `.mcp.json` left the command waiting forever with no output, and a symlink to a device file such as `/dev/zero` grew memory until the process was killed.

**What to do:**

* Check what sits at `.mcp.json` in your current directory. Replace it with an ordinary JSON file in the [project-scope format](/docs/en/mcp#project-scope), or delete it, then run the command again.

### MCP server was not saved or removed

This error means a command such as `claude mcp add` or `claude mcp remove` didn't get your change into `~/.claude.json`. Other Claude Code processes may have kept the file locked, or the file may be read-only or protected by a sandbox.

```text theme={null}
MCP server "example" was not saved to /home/user/.claude.json. If other Claude Code processes use that file, they may have kept it locked: add the server again, with CLAUDE_CODE_CONFIG_LOCK_WAIT_MS=60000 set to wait up to a minute. If that file is read-only or protected by a sandbox, make it writable or run the command outside the sandbox first.
```

After a remove, the message reads `was not removed from` in place of `was not saved to`, and `remove the server again` in place of `add the server again`. For a `local`-scope server, the path is followed by the project directory the entry belongs to, as `(local scope for /path/to/project)`.

**What to do:**

* **Other Claude Code processes are running**: the command waits about 10 to 20 seconds for the lock on the file, then gives up without writing. Run the same command again with [`CLAUDE_CODE_CONFIG_LOCK_WAIT_MS`](/docs/en/env-vars#variables) set to a longer wait in milliseconds, such as `60000`.
* **The file is read-only or sandbox-protected**: make the file the message names writable and run the same add or remove command again, or run that command outside the sandbox.

Before v2.1.283, `claude mcp add`, `claude mcp add-json`, and `claude mcp remove` reported success even when the change didn't reach the file. Before v2.1.318, the message didn't mention the lock, and Claude Code didn't read [`CLAUDE_CODE_CONFIG_LOCK_WAIT_MS`](/docs/en/env-vars#variables).

### MCP server may not have been saved or removed

You ran `claude mcp add`, `claude mcp add-json`, or `claude mcp remove` for a server in the `user` or `local` [scope](/docs/en/mcp#mcp-installation-scopes), and Claude Code couldn't read `~/.claude.json` back to confirm the change. The change may or may not be on disk. The parentheses after `to confirm the change` give the reason.

```text theme={null}
MCP server "example" may not have been saved: /home/user/.claude.json could not be read to confirm the change (EACCES: permission denied, open '/home/user/.claude.json'). Run `claude mcp get example` to check, then add the server again if it is missing.
```

After a remove, the message reads `may not have been removed` and ends with `then remove the server again if it is still listed`. If the reason is `the file was not found`, the server may still be configured.

Before v2.1.283, the commands reported success even when the change couldn't be confirmed.

**What to do:**

* Run `claude mcp get <name>` to check whether the change is on disk. For a `local`-scope server, run it from the project directory the server belongs to, since local scope is per project.
* If the server is missing after an add, or still listed after a remove, run the same add or remove command again.

### Server is Anthropic-hosted and doesn't support local OAuth

You started a sign-in for an MCP server whose URL points at an Anthropic-hosted connector host that authenticates through a third-party identity provider. These hosts include `microsoft365.mcp.claude.com`, `gmail.mcp.claude.com`, and `gcal.mcp.claude.com`.

The message appears in the `/mcp` panel or when you run `claude mcp login`:

```text theme={null}
"gmail" is Anthropic-hosted and doesn't support local OAuth. Connect it via Settings → Connectors on claude.ai (requires `claude auth login`), then it'll be available here automatically.
```

**What to do:**

* Remove your entry with `claude mcp remove <name>`, so it can't hide the claude.ai connector at the same URL
* After removing it, connect the service at [claude.ai/customize/connectors](https://claude.ai/customize/connectors), while signed in to the account you use in Claude Code. Once connected, [the connector appears in Claude Code automatically](/docs/en/mcp#use-mcp-servers-from-claude-ai) if your active authentication method is a claude.ai subscription login

### Server rejected the Authorization header minted by the configured headersHelper

An MCP server whose [`headersHelper`](/docs/en/mcp#use-dynamic-headers-for-custom-authentication) supplies the `Authorization` header answered the connection with HTTP 401 or 403, so Claude Code reports the connection as failed. Because the helper supplies the `Authorization` header, Claude Code [doesn't fall back to OAuth](/docs/en/mcp#authenticate-with-remote-mcp-servers) for the server:

```text theme={null}
Server rejected the Authorization header minted by the configured headersHelper (HTTP 401). Check that the helper command returns a valid credential for this MCP endpoint — OAuth fallback is disabled when the helper supplies Authorization.
```

Claude Code re-runs the helper on each connection attempt, so a retry after a transient rejection, such as a token-rotation race, can succeed with a fresh credential.

**What to do:**

* Run the `headersHelper` command yourself the way Claude Code runs it: from the [directory Claude Code runs it in](/docs/en/mcp#where-the-helper-runs), with the [environment variables Claude Code sets for it](/docs/en/mcp#use-dynamic-headers-for-custom-authentication), and without the [credential variables Claude Code removes](/docs/en/mcp#which-variables-a-helper-can-read) for a server from a project `.mcp.json`, a plugin, or a project agent file. Check that it prints an `Authorization` value the server's endpoint accepts
* After fixing the helper or its credential source, select the server in `/mcp` and choose **Reconnect**

Before v2.1.248, Claude Code ran OAuth discovery for a server whose helper supplied the `Authorization` header. That discovery could fail with `Incompatible auth server: does not support dynamic client registration` instead of reporting the rejected credential.

### MCP server rejected the elicitation capability

An MCP server built on Java MCP SDK 0.11.0 through 0.17.0 refused the connection. Those SDK versions can't parse the `form` and `url` [elicitation modes](/docs/en/mcp#elicitation-modes-claude-code-declares) that Claude Code declares in its handshake. The message reads:

```text theme={null}
This server (Java MCP SDK 0.17.0 or older) rejected Claude Code's elicitation capability. Set "bareElicitationCapability": true for it, or upgrade to Java MCP SDK 0.17.1+ (Spring AI 1.0.7+ or 1.1.6+).
```

**What to do:**

* Upgrade the server to Java MCP SDK 0.17.1 or later, or to one of the Spring AI releases the message names
* Or add `"bareElicitationCapability": true` to that server's entry in your MCP configuration, then restart Claude Code. The field is accepted on stdio, `sse`, `http`, and `ws` entries and requires Claude Code v2.1.281 or later

This `.mcp.json` entry sets the field for one HTTP server:

```json theme={null}
{
  "mcpServers": {
    "inventory": {
      "type": "http",
      "url": "https://mcp.example.com/mcp",
      "bareElicitationCapability": true
    }
  }
}
```

After the restart, `/mcp` shows the server as connected. Remove the field once you upgrade the server.

A server can also fail with its own error text, such as one containing `Unrecognized field "form"`. The same fixes apply.

### MCP permission prompt tool not found

The tool you passed to [`--permission-prompt-tool`](/docs/en/cli-reference#cli-flags) wasn't among the connected MCP tools when the run first needed a permission decision, either because its server never connected or because no connected server exposes a tool by that name. Claude Code still sends your prompt: the [non-interactive](/docs/en/headless) run exits with this error, and exit code 1, on the first tool call, so it produces no answer even though the request was made. Before the first prompt, Claude Code waits up to the per-server connection timeout of 30 seconds set by [`MCP_TIMEOUT`](/docs/en/env-vars) for that server to connect. Before v2.1.206, startup didn't wait for the server to finish connecting, so a slow-starting but healthy server produced this error too.

```text theme={null}
Error: MCP tool mcp__permissions__approve (passed via --permission-prompt-tool) not found. Available MCP tools: none
```

The list after `Available MCP tools:` names the MCP tools that were connected.

**What to do:**

* Check that Claude Code connects to the server: rerun your `claude -p` command with `--output-format stream-json --verbose`. In the [line with `"subtype":"init"`](/docs/en/headless#read-session-metadata), confirm that the `mcp_servers` field lists the server as `connected`. If it doesn't, see [the possible statuses and what to check](/docs/en/agent-sdk/mcp#error-handling).
* Confirm the tool name matches the `mcp__<server>__<tool>` name the server exposes
* If the server needs longer than 30 seconds to start, raise [`MCP_TIMEOUT`](/docs/en/env-vars)

### OAuth callback port is already in use

When you sign in to a remote MCP server with OAuth, Claude Code starts a local listener to receive the sign-in callback. If the port that listener needs is held by another process, the sign-in fails with this message. This mostly happens with a [fixed callback port](/docs/en/mcp#use-a-fixed-oauth-callback-port) set through the [`MCP_OAUTH_CALLBACK_PORT`](/docs/en/env-vars) variable or `--callback-port`, since without one Claude Code picks an available port.

```text theme={null}
OAuth callback port <port> is already in use — another process may be holding it. Run `lsof -ti:<port> -sTCP:LISTEN` to find it.
```

On Windows, the suggested command is `netstat -ano | findstr :<port>` instead.

**What to do:**

* Run the command from the message to find the process holding the port, and stop it or wait for it to finish
* If another program needs that port permanently, register a different redirect URI with the server and set its port with `MCP_OAUTH_CALLBACK_PORT` or `--callback-port`, whichever you use
* Then start the sign-in again, for example by selecting the server in `/mcp`

### No available ports for OAuth redirect

When you sign in to a remote MCP server with [OAuth](/docs/en/mcp#authenticate-with-remote-mcp-servers), Claude Code starts a local listener to receive the sign-in callback. The sign-in fails with this message when Claude Code can't bind a local port for it. Something on the machine is preventing it from listening on `127.0.0.1`, for example security software or a sandbox policy that denies local listeners.

```text theme={null}
No available ports for OAuth redirect
```

Before v2.1.268, Claude Code didn't fall back to an operating-system-assigned port, so the message also appeared when only its self-picked ports couldn't be bound. That can happen on Windows hosts where Hyper-V reserves port ranges that cover the ports Claude Code picks from.

**What to do:**

* Check whether security software or a sandbox policy blocks processes from listening on `127.0.0.1`, and allow Claude Code to bind a local port
* Then start the sign-in again, for example by selecting the server in `/mcp`

### /security-review fails without origin/HEAD

[`/security-review`](/docs/en/commands#all-commands) builds its review context by diffing your branch against `origin/HEAD`, the local ref that records which branch is the default on your `origin` remote. When that ref doesn't exist, the git commands that gather the diff fail and the review stops before it starts.

```text theme={null}
Error: Shell command failed for pattern "!`git diff --name-only origin/HEAD...`": [stderr]
fatal: ambiguous argument 'origin/HEAD...': unknown revision or path not in the working tree.
Use '--' to separate paths from revisions, like this:
'git <command> [<revision>...] -- [<file>...]'
```

The message may quote `git log` or a different `git diff` instead. Git creates `origin/HEAD` only when the remote advertises a default branch and your fetch refspec covers it, which a full `git clone` of a remote with commits does. The ref is missing in these setups:

* A single-branch or CI checkout, which fetches too narrow a refspec
* A remote whose server-side HEAD points at a branch nobody pushed
* A repository with no `origin` remote, or one you never fetched

Claude Code shows the same error for any skill that [injects dynamic context](/docs/en/skills#when-an-injected-command-fails), and a failed injected command aborts that skill's invocation.

Sibling strings fire before the command runs at all:

* `Shell command permission check failed for pattern "..."`: the command's permission check didn't allow it. See [Permission checks on injected commands](/docs/en/skills#permission-checks-on-injected-commands) for which results abort in each permission mode and when `allowed-tools` pre-approves a command
* ``Skill <name> requires bash (`shell: bash` in frontmatter) but Git Bash was not found``: the skill's frontmatter demands bash on a machine without it. Install Git for Windows or change the frontmatter to `shell: powershell`. See [How injected commands run](/docs/en/skills#how-injected-commands-run)

**What to do:**

* Create the ref by naming your remote's default branch: `git remote set-head origin <default-branch>`. This works whenever the local tracking ref `origin/<default-branch>` exists. If it doesn't, as in single-branch clones, fetch the branch first: run `git remote set-branches --add origin <branch>`, then `git fetch origin`, then rerun the set-head command. Rerun `/security-review`.
* If you'd rather not name the branch, run `git fetch origin` and then `git remote set-head origin --auto`, which asks the remote which branch is its default. It fails with `error: Cannot determine remote HEAD` when the remote advertises no default branch, because it is empty or its HEAD points at a branch nobody pushed; name the branch explicitly instead. It fails with `error: Not a valid ref` when your clone doesn't fetch that branch; widen the refspec as above first.
* If the repository has no remote, add one with `git remote add origin <url>` and fetch before creating the ref. If the remote is empty, push your branch first with `git push -u origin HEAD` and name that branch in the set-head command; `origin/HEAD` then points at the branch you just pushed, so `/security-review` sees an empty diff until the branch diverges from it.

### No shell command in a skill or command was run

`No shell command in <name> was run` means a `` !`<command>` `` [dynamic context command](/docs/en/skills#inject-dynamic-context) in that skill or command file contains a character that the Bash or PowerShell tool refuses:

* **Either tool**: a raw control character other than a tab or newline
* **PowerShell tool**: also U+FEFF or U+180E

The message ends with the refused command, showing each refused character as `�`, as in this Bash tool example:

```text theme={null}
No shell command in /my-skill was run, because the Bash tool does not accept one of them: command contains control characters that would be hidden in the approval dialog. Unprintable characters are shown as � below: remove them from the skill or command file, or from the arguments or options substituted into it.
build.sh --target�dist
```

**What to do:**

* Find each `�` in the command quoted at the end of the message. Remove the character it stands for from the [skill or command file](/docs/en/skills#where-skills-live), or from the arguments or [options](/docs/en/plugins/manifest-reference#user-configuration) substituted into the file.

### Skill, command, or hook over the 4,000,000-character limit

A message with `more than 4,000,000 characters` means a skill, a command, or a [prompt or agent hook](/docs/en/hooks#prompt-and-agent-hook-fields) didn't run. If you pasted long text as arguments, save it to a file, run `/clear`, since the text stays in the conversation, then pass its path.

If your `PreToolUse` prompt or agent hook is over the limit, a tool call that Claude makes directly isn't blocked. Use a [command hook](/docs/en/hooks#command-hook-fields), which has no such limit. For a call from code in Code Mode, see [Tool call ran after a hook failed](/docs/en/code-mode#tool-call-ran-after-a-hook-failed).

### Input must be provided when using `--print`

Bare `claude` needs stdout to be a terminal to start the interactive UI. When stdout is redirected, or the console isn't a real terminal, such as PowerShell ISE and some IDE output panes, `claude` runs [non-interactively](/docs/en/headless) instead. That is the same mode as `claude -p`, which requires a prompt, so the message names `--print` even when you didn't pass the flag. Passing `-p`/`--print` with no prompt and nothing piped on stdin produces the same error anywhere.

```text theme={null}
Error: Input must be provided either through stdin or as a prompt argument when using --print
```

**What to do:**

* For interactive use, run `claude` in a real terminal: Windows Terminal or the PowerShell console rather than ISE, and your IDE's integrated terminal rather than an output pane
* For one-shot use, pass the prompt: `claude -p "your question"`, or pipe it with `echo "your question" | claude -p`

### Claude Code can't read the keyboard here

You ran `claude` without [`-p`](/docs/en/headless), which starts an [interactive session](/docs/en/interactive-mode), but its standard input isn't a terminal. Something piped or redirected it, or the program that launched `claude` supplied its own input stream.

An interactive session needs a terminal to read your keystrokes from, and what Claude Code does without one depends on your platform:

* **Windows**: Claude Code prints the message to stderr and exits with code 1 instead of starting the interface
* **macOS and Linux**: Claude Code reads your keystrokes from `/dev/tty` and starts the session, with any piped text as your first prompt. You see the message when `/dev/tty` can't be opened, and its first line names `/dev/tty` in place of the Windows wording.

On Windows the message reads:

```text theme={null}
Claude Code can't read the keyboard here: stdin is not a terminal (it is piped, redirected, or supplied by the program that launched claude), and on Windows it can't fall back to the console for input yet.
Run claude directly in Windows Terminal, PowerShell, or Command Prompt, without piping or redirecting its input.
To send text as a prompt and print the reply instead, add -p; it also works with --continue and --resume <session-id> (for example: type notes.md | claude -p --continue).
```

**What to do:**

* To work interactively, run `claude` directly in a terminal, without piping or redirecting its input
* To get a reply without the interactive interface, for example from a script, add `-p` and give the prompt as an argument or on stdin, as in `claude -p "your question"` or `echo "your question" | claude -p`. The same works with `--continue` and `--resume <session-id>`.

Before v2.1.287, Claude Code started the interface instead of printing this message, then either showed nothing on screen or failed with an error containing `Raw mode is not supported`.

If you see `Raw mode is not supported` during `claude install` instead, see [`Raw mode is not supported` during install](/docs/en/troubleshoot-install#raw-mode-is-not-supported-during-install).

### Input contained only whitespace

In [non-interactive mode](/docs/en/headless), Claude Code refuses a prompt made up entirely of spaces, tabs, or newlines instead of sending it, because the API rejects messages with no visible text. Which message you see depends on where the blank prompt came from:

* **Prompt argument or piped stdin for `claude -p`**: `claude` exits with `Error: Input contained only whitespace. Provide a prompt with text through stdin or as a prompt argument when using --print`
* **Message submitted to a running `--input-format stream-json` or [Agent SDK](/docs/en/agent-sdk/overview) session**: Claude Code ends the turn without calling the model and the session stays usable. The refusal arrives as an informational message and as the turn's result text: `Blank prompt — the message was only whitespace, so nothing was sent to the model.`

Before v2.1.229, Claude Code sent the whitespace-only message to the API, which rejected the request with a 400 error.

**What to do:**

* Include visible text in the prompt. If a script builds the prompt from a variable or file, check that the source isn't empty before calling Claude Code.

### stream-json input carried over 256M characters with no newline

Your program sent more than 268,435,456 characters on stdin without a newline to a `claude -p --input-format stream-json` run, so Claude Code prints this error to stderr and exits with code 1 instead of buffering more input. The message states that budget as `256M`. Before v2.1.257, Claude Code buffered such input without limit, growing memory until the process crashed or was killed.

```text theme={null}
Error: stream-json input carried over 256M characters with no newline. Each stream-json message must be a single newline-terminated JSON line: either the producer is not newline-terminating its messages, or one message exceeded this budget.
```

Input this long without a newline usually means the producer isn't a stream-json producer at all, such as a binary file or plain log output piped in by accident. A single message over the budget fails the same check.

**What to do:**

* Check what's piped to stdin. With [`--input-format stream-json`](/docs/en/cli-reference#cli-flags), every message must be one newline-terminated JSON line
* To send plain text instead, drop `--input-format stream-json`; `claude -p` reads a plain-text prompt from stdin by default

### Unknown command

In an interactive terminal session, you submitted a `/` name that doesn't match any command in this session, so Claude Code reports the name instead of running anything:

```text theme={null}
Unknown command: /hepl. Did you mean /help?
```

Claude Code suggests the closest command name or alias that the menu lists in this session. When nothing is close, the message ends after the name. The cause is usually one of the following:

* A typo, such as `/hepl` for `/help`. [How the command menu matches what you type](/docs/en/commands#how-the-command-menu-matches-what-you-type) covers picking a close match before you submit
* A command that exists but isn't available in this session because a requirement isn't met, such as your platform, plan, or authentication method. See the entry for [`/web-setup`](/docs/en/web-quickstart#web-setup-shows-no-commands-match-or-unknown-command), [`/schedule`](/docs/en/routines#schedule-returns-unknown-command), or [`/auto-mode-setup`](/docs/en/auto-mode-config#auto-mode-setup-returns-unknown-command). Some commands answer with their own message when your organization's policy disables them, such as [`Cloud sessions are disabled by your organization's policy`](#cloud-sessions-are-disabled-by-your-organizations-policy)
* A command from a [plugin](/docs/en/plugins/overview) or [MCP server](/docs/en/mcp#use-mcp-prompts-as-commands) that isn't installed or connected in this session

Claude Code answers an unmatched `/` name this way only in an interactive terminal session. In every other session, it sends the prompt to Claude as a normal message instead, with a note that the command didn't run. Those sessions include:

* `-p` runs
* [Agent SDK](/docs/en/agent-sdk/overview) applications
* The Code tab of the [Desktop app](/docs/en/desktop)
* The chat panel of the [VS Code extension](/docs/en/vs-code)
* [Cloud sessions](/docs/en/claude-code-on-the-web) and [cloud scheduled tasks](/docs/en/routines)

For a built-in command that can't run in one of those sessions, Claude Code still answers that the command isn't available instead of sending it to Claude. Before v2.1.274, only cloud sessions and cloud scheduled tasks sent an unmatched name to Claude. Before v2.1.273, they answered `Unknown command` too.

Claude Code doesn't treat every prompt that starts with `/` as a command. It sends the prompt to Claude as a normal message when the first word after the `/` starts with punctuation, such as the `/--` that opens a Lean doc comment, or is a path such as `/var/log/syslog`.

Before v2.1.236, if you pressed `Enter` while the command menu listed a near match for the name you typed, Claude Code ran that match, so a typo such as `/hepl` ran `/help` instead of producing this message.

**What to do:**

* Run the suggested name, or type `/` followed by part of the name to see what's available in this session
* If Claude Code reports a documented command as unknown, check its row in the [commands reference](/docs/en/commands) for the requirement it names

### Diff is too large for ultrareview

The diff between your branch and the base branch, including uncommitted and staged changes, exceeds the size limits for an [ultrareview](/docs/en/ultrareview), so `/code-review ultra` and the `claude ultrareview` subcommand refuse the review before the cloud session starts. A refused review doesn't use a free run and doesn't bill usage credits. The message names the limits in effect, the size of your diff, and the files that contribute the most changed lines. Before v2.1.216, the message showed only the raw diff statistics.

```text theme={null}
Diff is too large for ultrareview: 812 files, 96,410 lines changed (limits: 500 files, 8,000 lines). Largest files: package-lock.json (41,904 lines), dist/bundle.js (18,210 lines), src/generated/api.ts (9,876 lines). Pass a closer base branch (`/code-review ultra <branch>`) to narrow the scope, or split the change.
```

Reviewing a pull request applies the same limits; that form of the message begins `PR #<N> is too large for ultrareview` and names the PR's file and line counts.

**What to do:**

* Pass a base branch closer to your work, such as `/code-review ultra develop`, so the review covers only the diff against that branch
* Split the change into smaller branches and review each one. The files the message names contribute the most changed lines, so start by moving those to their own branch.

### Could not find merge-base with the base branch

`/code-review ultra` and the `claude ultrareview` subcommand review the diff between your branch and a base branch, which needs a commit the two share. When `git merge-base` finds none, Claude Code refuses the review before the cloud session starts. On a clone Claude Code can verify is complete, with at least one branch, it falls back to [reviewing every tracked file](/docs/en/ultrareview#diff-limits-and-fallbacks) instead of refusing.

When Claude Code can't verify that your clone is complete, you see this refusal. You also see it in a repository where Claude Code can't diff every tracked file.

```text theme={null}
Could not find merge-base with main. Pass the base branch explicitly (e.g. `/code-review ultra develop`) or make sure you're in a git repo with a main branch.
```

The hint after the first sentence depends on what Claude Code observed:

* **You didn't pass a base branch**: Claude Code compared against the repository's default branch and suggests passing your base explicitly, as in the example above
* **You passed a base branch that was already in your clone**: the hint reads ``Make sure <branch> exists locally or on origin (try `git fetch origin <branch>`)``
* **You passed a base branch that wasn't in your clone**: Claude Code fetched it from origin before comparing. The hint reads ``<branch> was fetched from origin but shares no history with HEAD. If another branch is your real base, pass it explicitly (`/code-review ultra <branch>`)``; when Claude Code can't tell whether your clone is shallow, it suggests `git fetch --unshallow origin` instead. Before v2.1.221, the hint suggested `git fetch --unshallow origin` for every fetched base branch, and on a complete clone that command fails with `fatal: --unshallow on a complete repository does not make sense`.

**What to do:**

* If another branch is your real base, pass it explicitly: `/code-review ultra <branch>`
* If your clone might not have full history, run `git fetch --unshallow origin` and rerun the review

### Your checkout has no branches

A checkout can have commits but no branches: if you run `git init` followed by `git fetch <url>` and `git checkout FETCH_HEAD`, you get a detached HEAD with no refs. Claude Code packages your repository as a git bundle to upload it for an [ultrareview](/docs/en/ultrareview), and it can't bundle a repository that has no branches or other refs, so `/code-review ultra` and the `claude ultrareview` subcommand refuse the review before the cloud session starts.

```text theme={null}
Your checkout has no branches (detached HEAD only), which cloud review can't bundle. Create one first — `git checkout -b <name>` — then rerun /code-review ultra.
```

Before v2.1.221, Claude Code attempted to review every tracked file in this checkout, and the upload failed.

**What to do:**

* Create a branch at your current commit with `git checkout -b <name>`, then rerun the review

### No GitHub account is connected to your Claude account

You ran `/code-review ultra <PR#>` or `claude ultrareview <PR#>`, and before creating the cloud session Claude Code asks the server whether [the GitHub account connected to your Claude account](/docs/en/ultrareview#review-a-pull-request) can reach the PR's repository. No account is connected, or the connection expired, so the cloud clone would fail and Claude Code refuses the launch. Claude Code doesn't spend a free run or bill usage credits for a refused launch.

```text theme={null}
Ultrareview clones <owner>/<repo> in the cloud with the GitHub account connected to your Claude account, and none is connected (or the connection expired). To fix: run /web-setup to reuse your GitHub CLI login, or connect an account at https://claude.ai/connect-github — then re-run /code-review ultra 1234 (allow a minute after connecting).
```

When [`/web-setup`](/docs/en/web-quickstart#connect-from-your-terminal) isn't available in your session, the message names only the claude.ai link.

**What to do:**

* Run `/web-setup` to connect your GitHub CLI login to your Claude account, or connect an account at [claude.ai/connect-github](https://claude.ai/connect-github)
* Rerun the review a minute after connecting

Before v2.1.248, Claude Code didn't check this before launch.

### Your connected GitHub account can't see the repository

You ran `/code-review ultra <PR#>` or `claude ultrareview <PR#>`, and [the GitHub account connected to your Claude account](/docs/en/ultrareview#review-a-pull-request) can't read the PR's repository, so the cloud clone would fail and Claude Code refuses the launch. Claude Code doesn't spend a free run or bill usage credits for a refused launch.

```text theme={null}
Your connected GitHub account can't see <owner>/<repo> — usually the Claude GitHub app isn't installed on <owner> or wasn't granted this repo (web-connected accounts need it for private repos), or a different GitHub account is connected. To fix: run /web-setup to reuse your GitHub CLI login, or install the app at https://github.com/apps/claude/installations/new — then re-run /code-review ultra 1234.
```

When [`/web-setup`](/docs/en/web-quickstart#connect-from-your-terminal) isn't available in your session, the message names only the app install.

**What to do:**

* If your local `gh` CLI can read the repository, run `/web-setup` to connect that login to your Claude account
* Rerun the review after the change

Before v2.1.248, Claude Code didn't check this before launch.

### The GitHub App preflight failed transiently

You started a [cloud session](/docs/en/claude-code-on-the-web) from a local repository, and two steps failed together. Claude Code couldn't build or upload the bundle of your repository. Before the upload, it checked whether the cloud service can clone the repository from GitHub, and rather than a definite answer, that check ended in an error that a retry could clear, such as a network error, a timeout, or a temporary server error. The full message starts with what stopped the bundle, for example `Could not upload repo bundle (<error>)`, and ends with the preflight sentence:

```text theme={null}
Could not upload repo bundle (<error>). The GitHub App preflight failed transiently (network or service hiccup) — retry in a moment to start from GitHub instead
```

**What to do:**

* Rerun the command after a moment. When the GitHub check passes, Claude Code can start the session from a GitHub clone, so the failed upload no longer blocks the launch
* If retries keep failing, the start of the message names what stopped the upload. When that cause is something you can fix, fix it so the session can start from your local repository instead

Before v2.1.251, Claude Code ended the message with `Please set up GitHub on https://claude.ai/code` even when the GitHub check failed only transiently, and setup advice can't clear a transient failure.

### The repository upload can't follow a git setting

You started a [cloud session that uploads your local repository](/docs/en/claude-code-on-the-web#send-local-repositories-without-github), or an [ultrareview](/docs/en/ultrareview) of a branch, and the upload can't follow one of the git settings that decide which attribute rules apply to your files. If the upload went ahead and missed a rule, a file that git transforms before storing it, such as one a clean filter encrypts, could reach the cloud as it is on disk. Claude Code refuses the upload instead, and nothing is uploaded:

```text theme={null}
Not uploading this working tree: core.ignoreCase (which decides whether .gitattributes patterns match file names regardless of letter case) is set in <file>. The upload can’t follow that setting, so a file git changes before storing it (to encrypt it, for example) could be uploaded unchanged. Move the core.ignoreCase line into this repository’s .git/config or directly into your ~/.gitconfig, then retry.
```

The message names the setting and where it's set, and ends with the fix for the case you hit. The same refusal appears for `core.attributesFile` and `attr.tree`, each with its own fix.

The message can name a config file that your git configuration pulls in through an `include` or `includeIf` directive, even when that directive's condition doesn't apply to this repository.

**What to do:**

* Apply the fix in the message's final sentence

### GitHub isn't connected to your Claude account

You started a [cloud session](/docs/en/claude-code-on-the-web) from your local repository, for example with `/autofix-pr`. No GitHub account is connected to your Claude account, or the connection expired, so Claude Code refuses the launch:

```text theme={null}
GitHub isn't connected to your Claude account, so this repository can't be cloned in the cloud. Run /web-setup to connect with your GitHub CLI login, or connect on the web at https://claude.ai/connect-github
```

When you create a cloud scheduled task with [`/schedule`](/docs/en/routines#create-from-the-cli), the same message appears as a setup note that names the repository; the note doesn't block creating the task.

**What to do:**

* Run `/web-setup` to connect your GitHub CLI login to your Claude account, or connect an account at [claude.ai/connect-github](https://claude.ai/connect-github). See [GitHub authentication options](/docs/en/claude-code-on-the-web#github-authentication-options) for how the two differ.
* Rerun the command a minute after connecting

Before v2.1.268, Claude Code reported this as a temporary failure of the Claude GitHub App check and suggested retrying or installing the app; neither connects a GitHub account.

### A GitHub organization policy is blocking Claude

You ran a command at the Claude Code prompt that starts a cloud session, such as [`/autofix-pr`](/docs/en/claude-code-on-the-web#auto-fix-pull-requests). Before it creates the session, Claude Code checks Claude's access to the repository on GitHub, and GitHub refused because your GitHub organization has a policy that blocks Claude. Claude Code stops there and shows a message naming the policy.

When an IP allow list is what blocks the access, the message reads:

```text theme={null}
Your GitHub organization has an IP allowlist that is blocking Claude. Add Claude's IP ranges to your GitHub allowlist.
```

When single sign-on is what blocks it, the message reads:

```text theme={null}
Your GitHub organization requires single sign-on. Disconnect and reconnect GitHub on the Connectors page in Claude on the web, click Authorize next to your organization when GitHub asks, then try again.
```

When a Microsoft Entra ID Conditional Access policy is what blocks it, the message reads:

```text theme={null}
Your GitHub organization's identity provider (Microsoft Entra ID) has a Conditional Access policy that is blocking Claude. Ask your GitHub Enterprise or Entra ID admin to allow Claude in that policy.
```

**What to do:**

* **IP allow list**: ask an owner of your GitHub organization or enterprise to allow Anthropic's outbound IP addresses. See [GitHub allow lists and firewalls](/docs/en/network-config#github-allow-lists-and-firewalls) for the addresses and the GitHub settings to change.
* **Single sign-on**: first [sign in to your organization with single sign-on on GitHub](https://docs.github.com/en/enterprise-cloud@latest/apps/using-github-apps/saml-and-github-apps), then follow the message's steps at [claude.ai/customize/connectors](https://claude.ai/customize/connectors)
* **Conditional Access policy**: ask your GitHub Enterprise or Microsoft Entra ID administrator to allow Claude in that policy
* After the change, run the command again

### Single sign-on authorization needed

You ran [`/install-github-app`](/docs/en/github-actions#quick-setup) and chose a repository whose organization enforces SAML single sign-on. Before setup, Claude Code checks your access to the repository with the GitHub CLI, and GitHub refused that check because your `gh` token isn't authorized for the organization yet. The wizard shows the warning with the steps to authorize:

```text theme={null}
Single sign-on authorization needed
<owner>/<repo> belongs to an organization that enforces SAML single sign-on, and your GitHub CLI token isn't authorized for it yet.
```

**What to do:**

* Re-authorize your GitHub CLI login with the `repo` and `workflow` scopes by running `gh auth refresh -h github.com -s repo,workflow`, and authorize the organization when GitHub prompts for single sign-on
* If you authenticate with a personal access token in `GH_TOKEN`, open [github.com/settings/tokens](https://github.com/settings/tokens), select **Configure SSO** on the token, and authorize the organization
* Run `/install-github-app` again

Before v2.1.273, Claude Code showed the `Admin permissions required` warning for this condition instead.

### Couldn't resume the session

Claude Code couldn't read or process the saved transcript for the session you selected from the [`claude --resume` picker](/docs/en/sessions#use-the-session-picker), so it ends the process rather than continue in a partially loaded state. The message includes the command to retry:

```text theme={null}
Couldn't resume the session.
Run claude --resume <session-id> to try again, or claude to start a new session.
```

Claude Code exits with code 1 after showing the message. Before v2.1.216, a failed resume from the `claude --resume` picker stayed on the `Resuming conversation…` spinner indefinitely instead of showing this message.

**What to do:**

* Run `claude --resume <session-id>` with the session ID from the message to retry
* On a version before v2.1.285, if the retry fails the same way, run `claude update` and resume again. Those versions fail the resume when the saved transcript contains an entry they can't read.
* If the retry fails again, run `claude` to start a new session

### No conversation found with the session ID

You passed a session ID to `claude --resume <session-id>` and no saved transcript matched it:

```text theme={null}
No conversation found with session ID: <session-id>
```

Claude Code exits with code 1 after showing the message. Claude Code [searches the current project first, then every other project on this machine](/docs/en/sessions#resume-by-session-id-or-name) for the ID. Before v2.1.223, the lookup stopped at the current project directory and its git worktrees, so resume from the directory the session last worked in.

Common causes:

* **Mistyped ID**: for a non-interactive run, the ID is the `session_id` field of the [`--output-format json` output](/docs/en/headless#get-structured-output)
* **Deleted transcript**: Claude Code removes transcripts after the [retention period](/docs/en/sessions#where-transcripts-are-stored), 30 days by default, following the [retention sweep rules](/docs/en/claude-directory#cleaned-up-automatically)
* **Different machine**: Claude Code stores transcripts locally, so resume the session on the machine where it ran
* **Duplicate copies**: if you copied a project directory under `~/.claude/projects` so two transcripts carry the same ID, Claude Code reports this message rather than resume one copy arbitrarily

**What to do:**

* For an interactive session, open the [session picker](/docs/en/sessions#use-the-session-picker) with `claude --resume` and press `Ctrl+A` to widen it to every project on this machine, then select the session
* Sessions created with `claude -p` or the [Agent SDK](/docs/en/agent-sdk/overview) don't appear in the picker, so re-check the ID against the `session_id` your original run printed

### Windows reported an error (EBADF) when Claude Code read this session's transcript file

You resumed a session on Windows, its saved [transcript file](/docs/en/sessions#where-transcripts-are-stored) opened normally, and reading it then failed with the system error EBADF. The system error doesn't say why the read failed, so the message suggests likely causes and what to try:

```text theme={null}
Windows reported an error (EBADF) when Claude Code read this session's transcript file, although the file had opened normally. This can happen when other software intercepts file reads — security, encryption or endpoint-management tools, for example. If it keeps happening for this conversation, try excluding the folder that holds Claude Code's session transcripts from such software (the .claude folder in your user profile, unless the app or CLAUDE_CONFIG_DIR points Claude Code elsewhere), or adding Claude Code to its allowed applications, then resume again.
```

The message follows the command's own failure line, such as `Failed to resume session <session-id>`. A `claude --resume` or [`claude -p`](/docs/en/headless) command exits with code 1 after showing it. After `/resume` inside a session, your current session keeps running.

**What to do:**

* Exclude the folder that holds your session transcripts from software that scans or intercepts file reads, such as security, encryption, or endpoint-management tools. Transcripts live under `%USERPROFILE%\.claude\projects` by default, or under the directory [`CLAUDE_CONFIG_DIR`](/docs/en/env-vars) names
* If you can't add an exclusion, add Claude Code to that software's allowed applications instead
* Resume the session again

Before v2.1.282, the failure came with no explanation: `claude --resume <session-id>` ended at `Failed to resume session <session-id>`, and a `-p` run printed only the system error text, such as `Failed to resume session: EBADF: bad file descriptor, read`.

### Cannot switch renderers in this session

When you switch renderers, Claude Code restarts its process. You ran [`/tui`](/docs/en/fullscreen#enable-fullscreen-rendering) in a session Claude Code declines to restart, so it doesn't switch and saves nothing. Which message you see tells you the cause:

* `Cannot switch renderers while work is running in the background`: you have background work running that a restart would abandon, such as a background shell or a subagent. Wait for the work to finish or stop it with [`/tasks`](/docs/en/commands), then run `/tui fullscreen` or `/tui default` again
* `Cannot switch renderers in this session`: the session has restrictions Claude Code can't pass to the restarted process. Before v2.1.234, Claude Code restarted anyway and the relaunched session ran without them

In the restrictions message, the part in parentheses names the restrictions Claude Code found:

```text theme={null}
Cannot switch renderers in this session — it has restrictions a restart can't carry over (permission rules set for this session only). Nothing was changed. Running /tui fullscreen in a session started without them switches every later session too.
```

Each reason the message can show in parentheses:

* `launch flags: a custom system prompt, a tool allowlist, or restricted settings`: you started the session with a flag Claude Code doesn't pass back to the restarted process. These flags include [`--system-prompt`](/docs/en/cli-reference#cli-flags), `--system-prompt-file`, `--append-system-prompt-file`, a [`--tools`](/docs/en/cli-reference#cli-flags) allowlist, [`--setting-sources`](/docs/en/cli-reference#cli-flags), and [`--permission-prompt-tool`](/docs/en/cli-reference#cli-flags)
* `permission rules set for this session only`: a [permission update](/docs/en/hooks#permission-update-entries) from a hook or SDK caller added deny or ask rules with the `session` destination. Session-scoped allow rules don't trigger the refusal. A restart drops them, and Claude Code prompts again instead
* `ask-before-running rules with no command-line form`: a permission update from a hook or SDK caller added ask rules alongside the rules Claude Code passes back as `--allowed-tools` and `--disallowed-tools`. No flag exists for ask rules
* `permission rules a command line cannot carry intact` and `added directories a command line cannot carry intact`: a permission update added a rule or directory path mid-session. The restarted process's command line can't carry its text as the same value

**What to do:**

* In a session started without those restrictions, run `/tui fullscreen`, or `/tui default` to switch back. Claude Code saves the [`tui` setting](/docs/en/settings-reference#tui) there

### Can't restart while work is running or Remote Control is connected

Claude Code didn't restart, and your session keeps running as it was. Follow the fix in the message.

### Claude Code couldn't restart

When this message says your conversation is saved, the conversation is on disk and you can pick it up where it stopped. Claude Code was restarting itself, for example to switch to or from fullscreen rendering after you ran [`/tui`](/docs/en/fullscreen#enable-fullscreen-rendering), and couldn't start the new process, so it exited with status 1:

```text theme={null}
Claude Code couldn't restart. Your conversation is saved. Start Claude Code again and run /resume to pick it up.
```

When the restart had no conversation to reopen, for example because `/tui` was your first input in a new session, the message reads `Claude Code couldn't restart. Start Claude Code again.`

**What to do:**

* Run `claude` again in your shell. If the message said your conversation is saved, run [`/resume`](/docs/en/sessions#resume-a-session) in the new session and select the conversation. If it isn't in the list, [widen the session picker](/docs/en/sessions#where-the-session-picker-looks)
* If restarts keep failing, start Claude Code from your shell with [`claude --debug-file claude-debug.log`](/docs/en/cli-reference#cli-flags). If a restart from that session fails, `claude-debug.log` in the directory you started from records a `Failed to relaunch:` line with the operating system's error. Include that line when you [report the problem](#report-an-error)

### Couldn't open Claude Desktop

You ran [`/desktop`](/docs/en/desktop#coming-from-the-cli) or its alias `/app` in a session, or [`claude --desktop`](/docs/en/cli-reference#cli-flags) in your shell, and the system command Claude Code uses to open Claude Desktop failed. After `/desktop`, the session stays in the terminal; `claude --desktop` prints the message without the `Error:` prefix and exits with status 1.

The failed command appears in parentheses, as in this macOS example:

```text theme={null}
Error: Couldn't open Claude Desktop (`open` exited 1: LSOpenURLsWithRole() failed for the URL claude://resume?session=<session-id> with error -10814). Open Claude Desktop and try again.
```

**What to do:**

* Open Claude Desktop yourself, then run `/desktop` or `claude --desktop` again
* To read the failed command's full error output on macOS or Windows, try again with debug logging on, then check the debug log:
  * In a session, run `/debug`, then `/desktop`
  * In your shell, run `claude --desktop --debug-file <path>`

Before v2.1.285, the message ended `Open Claude Desktop and run /desktop again.` Before v2.1.275, it was `Failed to open Claude Desktop. Please try opening it manually.` and didn't say what failed.

### /terminal-setup left your Zed keymap unchanged

You ran [`/terminal-setup`](/docs/en/terminal-config#enter-multiline-prompts) in Zed, and Claude Code couldn't complete the update to your Zed `keymap.json`, so it left the file as it was.

Each message names the path to your keymap and includes the keybinding block to add yourself:

```text theme={null}
Couldn't update your Zed keymap, so it was left unchanged.
To add the binding yourself, add this block to the keymap array in <path to keymap.json>:
{ "context": "Terminal", "bindings": { "shift-enter": ["terminal::SendText", "\u001b\r"] } }
```

The first line of the message names the cause:

* `Couldn't read your Zed keymap, so it was left unchanged.`: Claude Code couldn't read the file, for example because of file permissions
* `Your Zed keymap isn't a readable list of keybindings, so it was left unchanged.`: the file read fine but doesn't parse as an array of keybinding blocks, even with `//` comments and trailing commas allowed
* `Your Zed keymap is a symbolic link, so it was left unchanged.`: `keymap.json` links to another file
* `Couldn't back up your Zed keymap; not modifying it.`: Claude Code couldn't copy the file to a `.bak` backup beside it, so it changed nothing
* `Couldn't update your Zed keymap, so it was left unchanged.`: the merged result didn't verify as a valid keymap carrying the binding, so Claude Code discarded it instead of writing. A keybinding block with a duplicated key can cause this

**What to do:**

* Copy the block from the message into the top-level array in your `keymap.json` at the path the message names
* For `isn't a readable list of keybindings`, fix the syntax error, or make the file's top-level value an array, then run `/terminal-setup` again

Before v2.1.247, `/terminal-setup` couldn't parse a Zed keymap that used `//` comments or trailing commas, and it replaced the entire file with only its own binding while reporting the binding as installed. To restore a keymap an earlier version replaced, use the `.bak` backup file described under [Enter multiline prompts](/docs/en/terminal-config#enter-multiline-prompts).

### Skill usage reports are not available on this connection

You ran [`/skill-doctor`](/docs/en/skills#find-unused-skills) over [Remote Control](/docs/en/remote-control), from your phone or browser. Claude Code doesn't send the skill usage report over Remote Control and replies with this message instead:

```text theme={null}
Skill usage reports are not available on this connection.
```

**What to do:**

* Run `/skill-doctor` in the terminal on the machine where the session is running, or run `claude -p "/skill-doctor"` there

### Custom output styles can't be selected over Remote Control

You ran [`/output-style`](/docs/en/output-styles#change-your-output-style) from the mobile app or web via [Remote Control](/docs/en/remote-control), or the command arrived in a message relayed into the session. Because such a turn may not come from the account owner, Claude Code lists and selects only [built-in styles](/docs/en/output-styles#built-in-output-styles) on it, and adds this notice whenever the command lists the styles or doesn't recognize the name you gave. A [custom style](/docs/en/output-styles#create-a-custom-output-style) name gets the same reply as a name that doesn't exist:

```text theme={null}
Custom output styles can't be selected over Remote Control or from a relayed message. Select one in the session itself, or pick a built-in style here.
```

**What to do:**

* Pick a built-in style, for example `/output-style concise`
* To use a custom style, set [`outputStyle`](/docs/en/settings-reference#outputstyle) in the project's `.claude/settings.local.json`, or run `/output-style <style>` at the session's own terminal if it has one

### Output styles are saved to local settings which this session doesn't load

You tried to switch [output styles](/docs/en/output-styles) with `/output-style <style>` or `/config outputStyle=<style>` in a session whose setting sources exclude `local`. Examples are an [Agent SDK](/docs/en/agent-sdk/typescript) session whose [`settingSources`](/docs/en/agent-sdk/typescript#options) leaves out `"local"` and a CLI session started with a [`--setting-sources`](/docs/en/cli-reference#cli-flags) value that leaves out `local`. Both commands save the style to `.claude/settings.local.json`, a file such a session never reads back, so Claude Code refuses instead of writing a setting that would have no effect:

```text theme={null}
Output styles are saved to local settings (.claude/settings.local.json), which this session doesn't load, so the style can't be changed here.
```

**What to do:**

* Add `local` to the session's setting sources and switch again
* Set the [`outputStyle`](/docs/en/settings-reference#outputstyle) key in a settings file the session does load, such as `.claude/settings.json` in the project or `~/.claude/settings.json`. In the TypeScript SDK, set `outputStyle` inside the inline `settings` object instead; see [Activate an output style](/docs/en/agent-sdk/modifying-system-prompts#activate-an-output-style)

### /recap only runs when you ask for it yourself

The [`/recap`](/docs/en/interactive-mode#session-recap) request didn't come from your own input. It arrived in a message relayed into the session from a Slack, Teams, or [project](/docs/en/claude-projects) thread, or in a prompt that a [cloud scheduled task](/docs/en/routines) or another program sent.

A relayed message gets the notice even when you wrote it yourself. Claude Code can't tell that a relayed or automated message came from the person whose account runs the session, so it answers with this notice instead of a summary:

```text theme={null}
/recap only runs when you ask for it yourself in this session: from the terminal, the Claude app or claude.ai/code, or over Remote Control. A message relayed from Slack, Teams or a project thread, or sent by a scheduled task or another program, can't request it.
```

A `/recap` you pass to `claude -p`, or that your own [Agent SDK](/docs/en/agent-sdk/overview) application sends to a session it launched, counts as your own input.

**What to do:**

* Open the session yourself and run `/recap` there: in its terminal, in the [Desktop app](/docs/en/desktop) or the [mobile app](/docs/en/mobile), at [claude.ai/code](https://claude.ai/code), or over [Remote Control](/docs/en/remote-control)
* If a cloud scheduled task or another program sent it, remove `/recap` from that prompt

Before v2.1.332, the notice said `sent by a routine or another program`.

### /feedback is disabled by your organization's policy

This message means product feedback is turned off, so the command you typed doesn't open the feedback dialog. An organization's policy and an earlier refusal both produce the message:

* **Organization policy**: your organization's policy doesn't allow product feedback from Claude Code. `/feedback`, `/bug`, and `/share` all answer with the message.
* **Earlier refusal**: the feedback service refused a report you sent, for example with [`Couldn't send feedback: Feedback has not been enabled for your organization.`](#couldnt-send-feedback) `/feedback` and `/bug` can then answer with the message. It lasts seven days from that refusal on this machine. This applies on every plan, including Pro and Max.

The message names the command you typed at the Claude Code prompt:

```text wrap theme={null}
/feedback is disabled by your organization's policy. To report a bug, open an issue at https://github.com/anthropics/claude-code/issues. Issues are public, so leave out anything confidential.
```

The message can also be its first sentence alone.

**What to do:**

* To report a bug, open an issue at [github.com/anthropics/claude-code/issues](https://github.com/anthropics/claude-code/issues). Anyone can read issues there, so leave out code, transcripts, and anything else confidential.
* After an earlier refusal, wait until the seven days have passed, then send a report again to see whether the service still refuses it

Before v2.1.319, an earlier refusal didn't produce this message.

Before v2.1.302, the full message read `/feedback is disabled by your organization's policy. Contact your organization admin to enable it.`

## Plugin errors

These errors come from [plugin](/docs/en/plugins/overview) and [marketplace](/docs/en/plugins/overview) configuration. For plugin problems that don't produce one of the messages on this page, such as a marketplace URL that doesn't load or a plugin that installs but doesn't appear, see [Plugin troubleshooting](/docs/en/plugins/troubleshooting).

### plugin eval is currently in early access

You ran [`claude plugin eval`](/docs/en/plugin-evals) or `claude plugin eval init` and it exited 1 with one of these messages before doing anything:

```text theme={null}
`plugin eval` is currently in early access
```

```text theme={null}
`plugin eval` is currently unavailable
```

The first message means your build is older than v2.1.269, the first version where the command is generally available. The second means Anthropic has switched the command off server-side; nothing on your machine turns it back on.

**What to do:**

* Run `claude --version`, then `claude update`, and run the command again in a fresh session. See the [requirements for plugin evals](/docs/en/plugin-evals#requirements)
* If you see the second message on a current build, try again later after another `claude update`

### Marketplace is registered from an untrusted source

For the cause and the fix, see [this message in plugin troubleshooting](/docs/en/plugins/troubleshooting#marketplace-is-registered-from-an-untrusted-source).

### Marketplace name is another spelling of a reserved name

The marketplace's name isn't itself a reserved name, but Claude Code treats it as another spelling of one. [Reserved names](/docs/en/plugins/marketplace-reference#reserved-name-spellings) lists which spellings count as a reserved name. Claude Code refuses such a name when you add the marketplace:

```text theme={null}
Failed to add marketplace: "claude.code.plugins" is another spelling of "claude-code-plugins", a reserved marketplace name.
```

When a marketplace is already registered under such a name, its entry stops loading, and `/plugin`, `claude plugin install`, and `claude plugin update` warn:

```text wrap theme={null}
known_marketplaces.json has an entry named "claude.code.plugins", another spelling of the reserved marketplace name "claude-code-plugins", so it is ignored. Remove it with: claude plugin marketplace remove claude.code.plugins
```

When the name would need shell quoting, the add-time refusal reads `This marketplace's name is another spelling of "<reserved>", a reserved marketplace name. It is not exactly the reserved name it appears to be.`

**What to do:**

* Rename the marketplace to a name that doesn't spell a reserved name and add it again
* For the ignored-entry warning, run the `claude plugin marketplace remove` command it gives, or remove the entry from `~/.claude/plugins/known_marketplaces.json`

### Claude Code refuses the marketplace name

A registered marketplace's name [impersonates an official Anthropic marketplace](/docs/en/plugins/marketplace-reference#reserved-names) under the rules that section lists.

If a marketplace was registered under such a name before the check blocked it, the marketplace and the plugins installed from it stop loading, because Claude Code checks the name every time it reads the marketplace's catalog. When the name imitates an official one, `claude plugin list` and the `/plugin` **Errors** tab report each affected plugin with a message that begins:

```text theme={null}
Claude Code refuses the marketplace name "anthropic-plugins-v2"
```

For an imitating name, the marketplace's own error reads `Claude Code refuses this marketplace's name: it looks like one of Anthropic's own` instead. `claude plugin marketplace add` refuses any impersonating name with `Marketplace name impersonates an official Anthropic/Claude marketplace`.

Before v2.1.282, `claude plugin list` and `/plugin` reported the plugins of an imitating name as failed to load, without naming the marketplace's name as the cause.

**What to do:**

* To keep a marketplace that a settings file declares inline with `"source": "settings"`, rename it before you remove the old name, because removing the marketplace also deletes its entry from your settings files. Claude Code v2.1.292 or later lists these steps in the message:
  1. In each settings file that lists the marketplace under `extraKnownMarketplaces`, give the entry's key and its `source.name` one new plain-ASCII name that doesn't look like an official one. If an administrator adds the marketplace through your organization's managed settings, the administrator does this step
  2. Run `claude plugin marketplace remove <old-name>`, or remove the old name in the **Marketplaces** tab in `/plugin`. This also uninstalls its plugins and deletes their data, options, and secrets [where it can](/docs/en/plugins/cli-reference#plugin-marketplace-remove)
  3. Start Claude Code again, in the project's folder if the file is a project's settings file. Then install the plugins from the renamed marketplace
* To keep any other marketplace, wait until its maintainer renames it, then run `claude plugin marketplace update <name>`
* To remove the marketplace, run `claude plugin marketplace remove <name>`. This also uninstalls its plugins and deletes their data, options, and secrets [where it can](/docs/en/plugins/cli-reference#plugin-marketplace-remove)
* If you publish the marketplace, rename it in your `marketplace.json`; users then update the marketplace instead of removing it

### Marketplace is already added from a different source

You named a new marketplace source with [`--marketplace <source>` on the install command](/docs/en/plugins/install#add-a-marketplace-and-install-in-one-command), in a session or from your shell. The catalog Claude Code fetched from that source has the same name as a marketplace you already added from a different source. Claude Code keeps the existing marketplace instead of replacing it, and the plugin isn't installed.

```text theme={null}
Marketplace "acme-tools" is already added from a different source (github:acme/plugins). To use this source instead, remove that marketplace first with /plugin marketplace remove acme-tools.
```

**What to do:**

* If the marketplace you already added is the one you want, install from it by name: `/plugin install <plugin>@<name>`
* To switch to the new source, run `/plugin marketplace remove <name>`, then retry the install

### Plugin command references user_config in a shell command

A plugin hook, [monitor](/docs/en/plugins/components#monitors), or MCP [`headersHelper`](/docs/en/mcp#use-dynamic-headers-for-custom-authentication) command references a `${user_config.KEY}` [plugin option](/docs/en/plugins/manifest-reference#user-configuration), and the substituted string would be passed to a shell. A configured value containing `$(...)`, backticks, or `;` would run as code there, so Claude Code refuses to start the component instead of substituting the value. The check runs on the command template, so the error appears even when no value is configured yet. Before v2.1.207, the value was substituted into the shell command.

The wording depends on which surface referenced the option. A shell-form hook reports:

```text theme={null}
Hook from plugin formatter@acme-tools references ${user_config.*} in a shell-form command. The substituted value would be re-parsed by the shell. Use exec form instead — {"command": "<executable>", "args": ["${user_config.KEY}", ...]} — or read $CLAUDE_PLUGIN_OPTION_<KEY> from the hook's environment. Command: ./scripts/notify.sh ${user_config.webhook_url}
```

A monitor reports:

```text theme={null}
Monitor "deploy-status" from plugin deploy-tools references ${user_config.*} in its command. The substituted value would be passed to a shell. Monitor commands cannot safely reference ${user_config.*}; have the monitor script read the value from a config file or prompt instead.
```

An MCP `headersHelper` reports:

```text theme={null}
headersHelper for MCP server 'internal-api' references ${user_config.*}. The substituted value would be passed to a shell; read the value inside the helper script instead (e.g. from an env var set in the server's "env" block).
```

**What to do:**

* For a hook, add an `args` array so it runs in [exec form](/docs/en/hooks#exec-form-and-shell-form), where each `${user_config.KEY}` becomes one argument with no shell in between. Or drop the reference and read the `$CLAUDE_PLUGIN_OPTION_<KEY>` environment variable inside the script
* For a monitor, drop the reference and have the monitor script read the value from a config file
* For a `headersHelper`, move `${user_config.KEY}` into the server's `headers` field, which isn't shell-parsed, or read the value inside the helper script

### Plugin archive integrity check failed

For the causes and the fix, see [this message in plugin troubleshooting](/docs/en/plugins/troubleshooting#plugin-archive-integrity-check-failed).

### Path escapes plugin directory

One of the plugin's component paths leads outside the plugin directory or couldn't be confirmed inside it, so Claude Code drops that path and loads the rest of the plugin. For a path the plugin declares in `plugin.json` or its [marketplace entry](/docs/en/plugins/marketplace-reference#plugin-entries), the component name in the message, such as `commands` or `hooks`, names the field that declared the path.

```text theme={null}
commands path escapes plugin directory: ./../shared.md
```

In `claude plugin` command output, the same error reads `Path escapes plugin directory: ./../shared.md (commands)`.

Claude Code rejects both a path that points outside the plugin as written, such as `../shared-utils`, and a symlink that leads outside the plugin and isn't one the [marketplace symlink rules](/docs/en/plugins/host-marketplace#share-files-within-a-marketplace-with-symlinks) allow. For a symlink, the message also says where the path resolves:

```text theme={null}
commands path escapes plugin directory: ./commands/deploy.md — it resolves to /home/user/shared/deploy.md, outside the plugin directory
```

A message that gives the full path of one of a marketplace plugin's own files, such as `hooks/hooks.json`, means Claude Code skipped that file. When Claude Code can't confirm the file is inside the plugin, or inside its marketplace for a plugin in a [local marketplace](/docs/en/plugins/loading#in-place-and-copied-plugins), it skips the file. The message reports these files under the component name shown:

* `hooks/hooks.json`: `hooks`
* `monitors/monitors.json`: `monitors`
* `SKILL.md` at the plugin root: `skills`

For example, this message is for a `hooks/hooks.json` that resolves outside both the plugin and its local marketplace:

```text theme={null}
hooks path escapes plugin directory: /home/user/my-marketplace/my-plugin/hooks/hooks.json — it resolves to /home/user/dotfiles/hooks.json, outside the plugin directory and its marketplace directory
```

On macOS and Linux, Claude Code also rejects a component path that contains a backslash anywhere in it, even when the path stays inside the plugin. A plugin whose component paths use Windows-style separators loads on Windows and triggers this rejection on the other platforms:

```text theme={null}
commands path escapes plugin directory: ./commands\deploy.md — its path contains a backslash, which is not resolved reliably on this platform
```

Before v2.1.251, Claude Code loaded a `commands` path declared in a marketplace entry even when it pointed outside the plugin directory.

Before v2.1.257, the check on paths the plugin declares looked only at the path's spelling, not at where a symlink leads.

**What to do:**

* If you installed the plugin and don't maintain it, report the message to its author
* For a path the plugin declares, move the referenced file inside the plugin directory and point the path at it with a `./` relative path
* If the path, or a folder above it inside the plugin, is a symlink leading outside the plugin, replace the symlink with a copy of what it points to
* If the message says a path the plugin declares contains a backslash, write the path with forward slashes, for example `./commands/deploy.md`
* If the message ends with `EACCES`, restore your execute permission on every directory leading to the file or folder the path names. Check the directories above the path, then follow each symlink you reach and check the directories leading to where it points. For any other error code, look it up in the [causes and steps for a path that couldn't be checked](#path-could-not-be-checked).
* To share files with other plugins in the same marketplace, link them with a symlink inside the plugin directory, following the [symlink rules](/docs/en/plugins/host-marketplace#share-files-within-a-marketplace-with-symlinks)

### Server file path not read

The `path not read` message means Claude Code didn't read an MCP or LSP server file that a plugin names, because of the file's path. The rest of the plugin loads, without the servers the file defines.

A `..` part counts even when the path stays inside the plugin, as in this example:

```text theme={null}
mcp-servers path not read: ./sub/../x.json is absolute or has a ".." part
```

**What to do:**

* If you installed the plugin and don't maintain it, report the message to its author
* If you maintain the plugin, keep the server file inside the plugin directory. Name it in the manifest or marketplace entry with a path that starts with `./` and has no `..`, for example `./servers/x.json`
* To share one server file between plugins in the same marketplace, link the file into each plugin with a symlink, following the [symlink rules](/docs/en/plugins/host-marketplace#share-files-within-a-marketplace-with-symlinks)

### Plugin not loaded: its manifest was not read

Claude Code couldn't confirm that a marketplace plugin's [manifest](/docs/en/plugins/manifest-reference) at `.claude-plugin/plugin.json` is inside the plugin, so it loads nothing from that plugin. For a plugin in a [local marketplace](/docs/en/plugins/loading#in-place-and-copied-plugins), Claude Code also couldn't confirm that the manifest is inside that marketplace. The message appears in the `/plugin` **Errors** tab, and the reason at its end says what Claude Code found.

For example, this message is for a plugin in a local marketplace whose `.claude-plugin` folder is a symlink leading outside the marketplace:

```text theme={null}
Plugin not loaded: its manifest /home/user/my-marketplace/my-plugin/.claude-plugin/plugin.json was not read, because it resolves to /home/user/dotfiles/my-plugin/.claude-plugin/plugin.json, outside the plugin directory and its marketplace directory
```

**What to do:**

* If the reason ends with `EACCES`, restore your execute permission on every directory leading to the manifest. Check the directories above the manifest, then follow each symlink you reach and check the directories leading to where it points. For any other error code, look it up in the [causes and steps for a path that couldn't be checked](#path-could-not-be-checked).
* If you maintain the plugin and the reason says where the manifest resolves, the `.claude-plugin` folder or `plugin.json` itself is a symlink that leads there. Replace that link with a copy of what it points to.
* If you installed the plugin and don't maintain it, report the message to its author

### Path could not be checked

Claude Code asked the operating system whether a plugin path exists and got an error other than "not found", so it doesn't load what the path names. How much of the plugin loads depends on which path failed:

* One of a plugin's [default component locations](/docs/en/plugins/manifest-reference#standard-layout), such as the `skills/` folder, the `monitors/monitors.json` file, or a [`SKILL.md` at the plugin root](/docs/en/plugins/components#skills): the plugin's other components still load
* The plugin's own directory: nothing from that plugin loads

In `/plugin`, the error names the path and the code the operating system returned:

```text theme={null}
skills path couldn't be checked: /home/user/my-plugin/skills (ELOOP)
```

In `claude plugin list`, the same error reads `Path not found: /home/user/my-plugin/skills (skills, ELOOP)`.

Causes that produce this error include:

* `ELOOP`: a symlink in the path points at itself or forms a loop
* `EIO` or `ESTALE`: the path is on a network mount that is broken or stale
* `EACCES`: one of the directories above the path denies you permission to traverse it

**What to do:**

* Replace a symlink that points at itself with a real folder, or delete it
* If the path is on a network mount, remount the share
* If the code is `EACCES`, restore your execute permission on the directories above the path
* Run `/reload-plugins` after fixing the path, or restart Claude Code, to load the plugin or component

Before v2.1.265, Claude Code treated a default component folder it couldn't check as absent and loaded the plugin without that component, with no error.

### Marketplace entry path does not stay inside the marketplace directory

The plugin's [marketplace entry](/docs/en/plugins/marketplace-reference#plugin-entries) declares a source path that Claude Code can't resolve to a location inside the marketplace's own directory, so the plugin doesn't install or load. The refusal covers:

* An entry path that is absolute, climbs out of the marketplace with `..`, or is spelled like a network path
* On macOS and Linux, an entry path that contains a backslash anywhere after the leading `./`
* An entry in a marketplace fetched from a remote source, such as git or a URL, that reaches its target through a symlink resolving outside the marketplace directory
* A relative entry in a marketplace added from a direct URL to its `marketplace.json`: Claude Code downloads only that file, so no local plugin files exist for the path to name. See [Plugins with relative paths fail in URL-based marketplaces](/docs/en/plugins/troubleshooting#plugins-with-relative-paths-fail-in-url-based-marketplaces)

`claude plugin install` reports the refusal like this:

```text theme={null}
Cannot install my-plugin@my-marketplace: its marketplace entry path does not stay inside the marketplace directory (an absolute, climbing, network-shaped, backslash-containing or link-traversing entry, an entry of a fetched marketplace that resolves or opens outside its tree — or a relative entry in a url-catalog marketplace, which has no local directory)
```

When an already-installed plugin's entry fails the same check, `claude plugin list` shows the plugin as `failed to load` with:

```text theme={null}
Plugin source path refused: ./my-plugin does not stay inside its marketplace directory. Check that the marketplace entry has a plain relative path.
```

**What to do:**

* If you maintain the marketplace, write the entry's `source` as a plain relative path with forward slashes, such as `./plugins/my-plugin`, and keep any symlink it crosses pointed inside the marketplace directory
* If you added the marketplace from a direct URL, relative entries can't resolve. Ask the marketplace author to use [another plugin source](/docs/en/plugins/marketplace-reference#plugin-sources), or add the marketplace from its git repository instead

### Failed to load marketplace configuration

Claude Code keeps the plugin marketplaces you've added in a registry file at `~/.claude/plugins/known_marketplaces.json`. A plugin command that needs the registry, such as `claude plugin install`, fails with one of two messages when Claude Code can't use the file:

* `Failed to load marketplace configuration`: the file exists but isn't valid JSON or can't be read. An empty file fails this way too.
* `Marketplace configuration file is corrupted`: the file is valid JSON but its contents don't match the registry schema.

With an empty file, `claude plugin install` reports:

```text theme={null}
✘ Failed to install plugin "my-plugin": Failed to load marketplace configuration: JSON Parse error: Unexpected EOF
```

Before v2.1.246, `claude plugin install` didn't report this failure.

**What to do:**

* Open `~/.claude/plugins/known_marketplaces.json` and repair the JSON, or fix the entries the message names as not matching the registry schema
* If you can't repair it, delete the file or replace its contents with `{}`, then re-add each marketplace with `claude plugin marketplace add <source>`. Claude Code re-registers the marketplaces your user or managed settings declare in [`extraKnownMarketplaces`](/docs/en/settings-reference#extraknownmarketplaces) the next time you start it in a folder you've trusted.

### Plugin is required by your organization

You ran `claude plugin disable`, or used the `/plugin` **Installed** tab, to turn off a [plugin synced from claude.ai](/docs/en/plugins/loading#synced-plugins) that your organization marks as required:

```text theme={null}
Plugin "<name>@synced" is required by your organization and can't be disabled here. Contact your admin to change it.
```

Claude Code saves nothing and the plugin stays enabled.

When you try to disable a plugin that a required plugin depends on, Claude Code refuses the same way, with a message naming the required plugin that needs it.

**What to do:**

* Ask an Owner of your claude.ai organization to change the plugin's required status on the [plugins page in **Organization settings**](https://claude.ai/admin-settings/skills?tab=inventory)

### Plugin was not uninstalled

You ran [`claude plugin uninstall`](/docs/en/plugins/cli-reference#plugin-uninstall), or chose **Uninstall** in the `/plugin` **Installed** tab, and the uninstall stopped with a message starting `"<plugin>" was not uninstalled:`. If the text after that colon starts with `installed_plugins.json` instead of naming a settings file, the cause is content in `installed_plugins.json` that this version of Claude Code can't read. For that form, see [`installed_plugins.json` holds a record this version can't read](/docs/en/plugins/troubleshooting#installed-plugins-json-holds-a-record-this-version-cannot-read).

When Claude Code removed the plugin's entry from `enabledPlugins` and read that scope's settings files back, either the plugin was still switched on there, or a file that could switch it on couldn't be read or checked. Deleting the plugin's saved options, secrets, and data while a settings entry could switch it back on would lose them, so the uninstall stops instead: the plugin stays installed and nothing it saved is deleted.

```text theme={null}
✘ Failed to uninstall plugin "formatter": "formatter" was not uninstalled: it is still switched on in /home/user/project/.claude/settings.local.json, although the settings change reported no error. It is still installed. Take it out of "enabledPlugins" in that file yourself, then uninstall it again.
```

The middle of the message names the file and the cause:

* `it is still switched on in <file>, although the settings change reported no error`: the settings write reported success but the entry is still there when the file is read back
* `it is still switched on in <file>, and the settings change failed (<error>)`: the file couldn't be saved, for the reason in parentheses
* `<file> is there and could not be read`: the file exists but couldn't be read as settings, for example because it isn't valid JSON, so it may still enable the plugin
* `<file> (not read: it is on a network path or is a link to one, or could not be checked)`: Claude Code didn't read the project or local settings file because the file, or the `.claude` folder that holds it, is a link that leads to a network location, or because it couldn't examine that path

`claude plugin uninstall` exits 1, and with `--json` the result carries `failureCode: "settings_still_on"`. `/plugin` shows the same message.

**What to do:**

* Follow the last sentence of the message: repair or replace the settings file it names, or remove the plugin's entry from `enabledPlugins` in that file yourself, then run the uninstall again

### Skipping connection (recent failure cached; retries automatically in 15 min, or edit the plugin config to retry now)

This message means Claude Code didn't start a stdio [MCP server that a plugin provides](/docs/en/mcp#plugin-provided-mcp-servers), because a connection to that server failed less than 15 minutes earlier:

```text theme={null}
Skipping connection (recent failure cached; retries automatically in 15 min, or edit the plugin config to retry now)
```

The session continues without the server's tools, and Claude Code doesn't try the server again in that session when the 15 minutes end. When you start a new session or [`claude -p`](/docs/en/headless) run at least 15 minutes after the most recent failed connection, Claude Code tries the server again.

**What to do:**

To have Claude Code try the server again without waiting:

* **In an interactive session**: run `/mcp`, select the server, and select **Reconnect**
* **In an [Agent SDK](/docs/en/agent-sdk/overview) application**: call [`reconnectMcpServer()`](/docs/en/agent-sdk/typescript#methods) in TypeScript or [`ClaudeSDKClient.reconnect_mcp_server()`](/docs/en/agent-sdk/python#methods) in Python with the server's name
* **In `claude -p`**: start an interactive session that loads the same plugin, on the same machine and with the same operating system account and [`CLAUDE_CONFIG_DIR`](/docs/en/env-vars) value as your runs. Reconnect the server there from `/mcp`. Once it connects, Claude Code tries the connection in your next run.
* **If you're developing the plugin**: change the server's `command`, `args`, or `env` in the plugin's `.mcp.json` or `plugin.json`. Claude Code tries the connection in the next session or `claude -p` run that loads the changed entry.

The message replaces the error from the failed connection. If the new attempt fails too, Claude Code reports that attempt's error instead of this message.

## Tool errors

These errors come from Claude's tool calls. Claude corrects most tool errors on its own. When one needs a change from you, that error's **What to do** list says what to change.

### No such tool available

Claude called a tool by a name that isn't in the session's tool list. Claude Code returns the error to Claude as the tool call's result, and the turn continues. When Claude Code can tell why the tool is missing, it adds a sentence after the tool name that gives the reason or names the tool to call instead, as in the second line:

```text theme={null}
Error: No such tool available: <tool name>
Error: No such tool available: read. Tool names are case-sensitive: call Read instead.
```

Right after you resume a session, an MCP server can still be on its first connection attempt when Claude calls one of its tools. Claude Code then [waits for the server](/docs/en/mcp#tool-availability) and returns this error if the tool still isn't available when the wait ends. Before v2.1.284, such a call failed at once instead of waiting.

A call whose tool name Claude Code [cut to 200 characters](#tool-use-name-over-200-characters) also fails with this error.

**What to do:**

* If it happens once, you don't need to do anything. Claude reads the error and the turn continues.
* If calls to an MCP server's tools keep failing with this error, run `/mcp` in the session or `claude mcp list` in your shell to check the server's [status](/docs/en/mcp#server-status), and reconnect a failed server from `/mcp`. In the Agent SDK, see [Error handling](/docs/en/agent-sdk/mcp#error-handling).

### MCP server connection closed before the tool call was answered

A tool call to an HTTP [MCP server](/docs/en/mcp) or a [claude.ai connector](/docs/en/mcp#use-mcp-servers-from-claude-ai) lost its connection before the server answered, so Claude Code can't tell whether the tool ran:

```text theme={null}
MCP server "<name>" connection closed before the tool call was answered. The tool may have run: check whether it did before running it again.
```

Repeating the call could repeat the tool's action, such as creating a second issue.

**What to do:**

* Check in the service the tool acts on whether the action happened, for example whether the issue or record it was meant to create is there
* If the action happened, don't run the tool again. Claude received this message in place of the tool's result, so tell Claude the outcome.
* If the action didn't happen, ask Claude to run the tool again. You don't need to reconnect the server first, because Claude Code connects to it again for the next call to one of its tools. If that connection fails too, see [Mid-session drops of a remote server](/docs/en/mcp#mid-session-drops-of-a-remote-server).
* If you build the server and the tool is safe to call twice, [mark it as safe to repeat](/docs/en/mcp#tool-calls-pending-when-a-connection-closes) so that Claude Code can repeat a lost call

### MCP server is disabled

This message in a tool result means Claude called a tool on an [MCP server](/docs/en/mcp) that is [turned off](/docs/en/mcp#disable-a-server-without-removing-it). Claude Code didn't connect to the server, so the tool didn't run, and Claude received this text in place of a result:

```text wrap theme={null}
MCP server "<name>" is disabled — re-enable it via /mcp to use its tools
```

**What to do:**

* If you meant to turn the server off, you don't need to do anything
* If Claude needs the server's tools, turn it back on from `/mcp` at the Claude Code prompt
* In an [Agent SDK](/docs/en/agent-sdk/overview) application, turn the server back on by calling [`toggleMcpServer()`](/docs/en/agent-sdk/typescript#togglemcpserver) in TypeScript with `enabled` set to `true`, or [`toggle_mcp_server()`](/docs/en/agent-sdk/python#claudesdkclient) in Python with `enabled` set to `True`

### MCP tool call timed out with the server's question unanswered

In [non-interactive mode](/docs/en/headless), an [MCP server](/docs/en/mcp) asked for input through [elicitation](/docs/en/mcp#respond-to-mcp-elicitation-requests) during a tool call, and the call's time limit ran out before an answer came:

```text theme={null}
MCP server "<name>" tool "<tool>" timed out after <N>s. The server asked the user a question, and no answer came before the time limit. Do not call this tool again in this turn. Tell the user that the server's question got no answer, and wait for their reply.
```

Before v2.1.310, the result ended at `timed out after <N>s` and said nothing about the question.

**What to do:**

* Set up an [`Elicitation` hook](/docs/en/hooks#elicitation) that answers the server's requests
* In a TypeScript Agent SDK application, make your [`onElicitation`](/docs/en/agent-sdk/typescript#options) callback return its answer before the limit runs out
* To give an answer more time, set a longer [`timeout`](/docs/en/mcp#time-limits-on-mcp-tool-calls) in milliseconds in the server's configuration entry, such as `"timeout": 600000` for 10 minutes
* Run the task in an interactive session instead and answer the server's [dialog](/docs/en/mcp#respond-to-mcp-elicitation-requests) yourself

### Permission prompt tool returned an invalid result

The tool you passed to [`--permission-prompt-tool`](/docs/en/cli-reference#cli-flags) returned an answer Claude Code couldn't read, so the tool call waiting on it didn't run, even if the answer allowed the call:

```text wrap theme={null}
Permission prompt tool returned an invalid result. Expected a single text block param with type="text" and a string text value.
```

**What to do:**

* Return one text block whose text is `{"behavior": "allow"}` or `{"behavior": "deny", "message": "<reason>"}`. To change the input, add `updatedInput` to the `allow` object. From v2.1.86 through v2.1.206, an `allow` needed `"updatedInput": {}` to keep the input.
* Return no [`structuredContent`](/docs/en/agent-sdk/custom-tools#return-structured-data), which your MCP SDK may add on its own. For example, register the tool:
  * **`FastMCP` or `MCPServer` from `mcp.server`**: with `structured_output=False`
  * **`FastMCP` from `fastmcp`**: with `output_schema=None`, and return a string
  * **MCP TypeScript SDK**: without `outputSchema`
* If the error comes only with inputs of about 40 KB or more, don't copy the input into `updatedInput` or a deny's `message`. To change an input that large, [raise your prompt tool's output limit](/docs/en/mcp#raise-the-limit-for-a-specific-tool).

### Agent would be spawned with zero tools

Every entry in the subagent's [`tools` list](/docs/en/sub-agents#supported-frontmatter-fields) failed to match a usable tool, so Claude Code refused to launch the subagent: with no tools, it couldn't act. The message groups your entries by what went wrong:

* **Unrecognized**: the entry matches no tool name, usually a typo such as `Grpe` for `Grep`.
* **Not available to subagents**: the entry names a real tool that [subagents can't use](/docs/en/sub-agents#available-tools). Background subagents keep a smaller built-in tool set, so an entry that only a foreground subagent can use lands here when the subagent would run in the background, which is the default. If you list `Agent`, the message reports it under the next group instead.
* **Matched no tools in this session**: the entry is valid but no tool in the current session matches it right now, such as `mcp__github__*` with no GitHub MCP server connected, or `Agent` for a subagent at the [depth limit](/docs/en/sub-agents#let-subagents-spawn-their-own-subagents).

Omitting the `tools` field never triggers this refusal. If you leave the `tools` list empty, or `disallowedTools` removes every entry in it, Claude Code also skips the refusal and launches the subagent without tools.

Before v2.1.208, the subagent launched with no tools and could return an empty or confusing result.

```text theme={null}
Agent 'code-reviewer' would be spawned with zero tools — refusing. Its tools list resolved to nothing: unrecognized [Grpe]. Fix the agent's tools frontmatter or pass a different subagent_type.
```

**What to do:**

* Correct each entry the error names against the [tools available to subagents](/docs/en/sub-agents#available-tools)
* Remove entries for tools the session doesn't have, such as MCP tools from a server that isn't connected
* If the entry names a connected MCP server, compare the entry with that server's name as the server's [tool names](/docs/en/permissions#mcp) spell it, such as `reports__v2` in `mcp__reports__v2__get_totals`. For that server, write `mcp__reports__v2__*`, which is `mcp__` followed by the whole name and `__*`. With the shorter `mcp__reports`, which names a server called `reports`, the subagent gets none of the `reports__v2` tools
* For a tool that [background subagents drop](/docs/en/sub-agents#available-tools), such as `CronCreate`, remove the entry
* To keep a tool such as `CronCreate` instead, [let Claude wait for the subagent](/docs/en/sub-agents#let-claude-wait-for-a-subagent), since a subagent Claude waits for runs in the foreground and keeps the tool. If the definition sets `background: true`, remove that field first, because it keeps the subagent in the background
* Delete the `tools` field instead of listing tools to give the subagent every [tool available to subagents](/docs/en/sub-agents#available-tools)
* For a `tools` list that contains only `Agent`, raise the [depth limit](/docs/en/sub-agents#let-subagents-spawn-their-own-subagents) or give the agent at least one other tool: Claude Code withholds `Agent` at that limit, so a list with nothing else in it resolves to no tools

### File is covered by a Read deny rule

The Edit or Write tool was called on a path matched by a [`Read` deny rule](/docs/en/permissions#read-and-edit), including creating a new file at that path. Both tools change content Claude has to be able to read back, so Claude Code refuses the call before any file access. NotebookEdit isn't covered by `Read` deny rules. Before v2.1.228, the rule blocked the Edit tool only, and before v2.1.208, only an `Edit` deny rule blocked edits.

```text theme={null}
File is covered by a Read deny rule in your permission settings and cannot be edited.
```

When Claude Code refuses the Write tool, the message ends `and cannot be written` instead.

**What to do:**

* If Claude should be able to change the file, remove or narrow the `Read` deny rule in `/permissions` or in [settings](/docs/en/settings-reference#permission-settings)
* If the file must stay untouched, keep the rule and add an `Edit` deny rule for the same path to block the NotebookEdit tool too

### Setting blocks writes outside the working directories

When Claude tries to write a file and the tool call fails with this message, the path is outside the session's [working directories](/docs/en/permissions#working-directories) and [`permissions.blockWritesOutsideWorkingDirectories`](/docs/en/settings-reference#permissions-blockwritesoutsideworkingdirectories) is on:

```text wrap theme={null}
<path> is outside <dirs>; the permissions.blockWritesOutsideWorkingDirectories setting blocks writes outside the working directories. Ask the user to add the directory with /add-dir, or to remove that setting and restart Claude Code.
```

Claude Code refuses that write in every permission mode. The refusal can also read:

```text wrap theme={null}
<path>: Writes outside the working directories are blocked (permissions.blockWritesOutsideWorkingDirectories). Add the directory with /add-dir, or remove that setting and restart Claude Code.
```

Before v2.1.347, both messages ended with `remove that setting`.

**What to do:**

* If Claude shouldn't write there, do nothing
* To let Claude write to an existing directory that contains the path, run `/add-dir <directory>` at the Claude Code prompt, or pass `--add-dir <directory>` when you start Claude Code
* If the path is a Claude Code settings file, such as `~/.claude/settings.json`, edit it yourself. Adding its directory with `/add-dir` doesn't help, because Claude Code then refuses the write [as a settings file](#writes-to-claude-code-settings-files-are-blocked).
* To keep a directory writable in every session, list it under [`permissions.additionalDirectories`](/docs/en/settings-reference#permissions-additionaldirectories) in your user or managed settings
* To turn `permissions.blockWritesOutsideWorkingDirectories` off, remove it from every settings file that sets it, then restart Claude Code
* If none of your settings files has `permissions.blockWritesOutsideWorkingDirectories`, it can come from `--settings` or from a host application. Claude Code also refuses these writes while it can't read `permissions` in your [managed settings](/docs/en/managed-settings#keys-that-fail-closed). Ask whoever launches or manages the session.

### Writes to Claude Code settings files are blocked

When Claude tries to write a file and the tool call fails with this message, Claude Code treats the file as one of its settings files and [`permissions.blockWritesOutsideWorkingDirectories`](/docs/en/settings-reference#permissions-blockwritesoutsideworkingdirectories) is on:

```text wrap theme={null}
<path>: Writes to Claude Code settings files are blocked while permissions.blockWritesOutsideWorkingDirectories is on, because a settings file can lift that block. While a managed settings folder cannot be resolved, any .json file counts as one.
```

**What to do:**

* To change a setting, edit the settings file yourself
* To let Claude edit settings files again, remove `permissions.blockWritesOutsideWorkingDirectories` from every settings file that sets it, then restart Claude Code
* If the file isn't one of your settings files, find it among the other files Claude Code treats as settings files:
  * **A file you passed to `--agents` or `--mcp-config`**: edit it yourself
  * **The stored copy of [server-managed settings](/docs/en/server-managed-settings#security-considerations) and the files kept with it**: ask an [Owner](/docs/en/server-managed-settings#access-control) to change the setting in server-managed settings.
  * **Any `.json` file, while Claude Code can't work out where the [`managed-settings.d/`](/docs/en/managed-settings#split-a-file-based-policy-across-teams) folder leads**: ask your administrator to check that folder

### Path cannot contain null bytes

A file tool call's path or pattern argument contained a null byte, which file systems and search tools can't accept. Read, Write, Edit, NotebookEdit, Glob, and Grep check for this, and the message names the tool and the argument:

```text theme={null}
Read file_path cannot contain null bytes (\0). Remove the null byte and try again.
```

The tool call fails, Claude sees the error, and the turn continues.

**What to do:**

* Nothing on your side: the error is returned to Claude as the tool's result, and the message itself tells Claude to remove the null byte and try again

Before v2.1.281, a null byte in a Read, Write, Edit, or NotebookEdit path ended the whole turn with an error naming `Path contains null bytes`, and the tool never ran.

### Command contains an invisible character

The [PowerShell tool](/docs/en/tools-reference#powershell-tool) refused to run a command that contains U+FEFF or U+180E:

```text theme={null}
Error: command contains the invisible character U+FEFF (byte order mark) or U+180E (Mongolian vowel separator), and was not run. Remove the character, keep the text that needs it in a file that the command reads, or write it as $([char]0xFEFF) or $([char]0x180E) inside a double-quoted string
```

**What to do:**

* **For a command Claude wrote**: you have nothing to fix. The message tells Claude how to rewrite the command.
* **For a skill or command file**: the message follows `No shell command in <name> was run`. See [where to find the character and remove it](#no-shell-command-was-run).

### Approved command was not run after Claude Code restarted

A shell command you approved didn't run, and Claude receives this message as the command's result:

```text wrap theme={null}
This call was not run. Claude Code could not confirm that the shell is back in the directory where it was approved. That directory may be gone or replaced, lie outside the directory where the session started, or be one that Claude Code needs approval to enter or is not allowed to examine. The shell's directory is <directory>. If the command still makes sense, cd to the directory it was meant for and make the call again; it may need approval again.
```

The message's third sentence can instead read `It does not keep track of that directory across a restart in a session that has been in a worktree.`

**What to do:**

* Let Claude continue, and answer the prompt if you're asked to approve the command again.

### File is too large to read as an image

Claude tried to read a file as an image with the [Read tool](/docs/en/tools-reference#read-tool-behavior), and the file is larger than 128 MB, the most Read loads from an image file. Nothing was read, and Claude receives this error as the tool result:

```text wrap theme={null}
File is too large to read as an image (the limit is 128MB): <path>. If it is an image, resize it or export a smaller copy, then read that.
```

When the path is a pipe or a device rather than a regular file, Read stops once more than 128 MB has arrived and returns this error instead:

```text wrap theme={null}
Cannot read this as an image: <path> is a pipe or a device, not a regular file, and it sent more than 128MB without ending.
```

**What to do:**

* If Claude followed the `File is too large` message and went on to resize the image or read a smaller copy, do nothing
* If Claude stopped at the error, export a copy under 128 MB yourself, for example at a lower resolution, and point Claude at that file
* If the path was a pipe or a device, point Claude at a regular image file instead

### subagent_type is required

```text theme={null}
subagent_type is required: the general-purpose agent is not available in this session. Available agents: ...
```

Claude called the [Agent tool](/docs/en/tools-reference#agent-tool-behavior) without a `subagent_type`, and this session has no [general-purpose subagent](/docs/en/sub-agents#built-in-subagents) to fall back on. That is the case in two setups:

* [`CLAUDE_AGENT_SDK_DISABLE_BUILTIN_AGENTS=1`](/docs/en/env-vars) is set in non-interactive mode, which removes every built-in subagent
* The session's main-thread agent has a [`tools: Agent(...)` allowlist](/docs/en/sub-agents#restrict-which-subagents-can-be-spawned) that leaves out `general-purpose`

**What to do:**

* Usually nothing: the message lists the subagents the session does have, so Claude can retry with one of them
* If Claude keeps failing, add `general-purpose` to the `tools: Agent(...)` allowlist, or unset `CLAUDE_AGENT_SDK_DISABLE_BUILTIN_AGENTS`

Before v2.1.235, the same call failed with `Agent type 'general-purpose' not found`.

### Memory index is over its read limit

Claude wrote to the [auto memory](/docs/en/memory#auto-memory) index `MEMORY.md` and left it over one of its read limits: 200 lines or 25KB. The write succeeded, but only the first 200 lines or 25KB, whichever comes first, load at the start of a session, so everything past the limit is dropped each time the index is read. Before v2.1.210, an over-limit index was silently truncated on the next load with no write-time signal.

```text theme={null}
Error: this write left the memory index at MEMORY.md at 214 lines, over its 200-line read limit. The write succeeded, but everything past the limit is silently dropped each time the index is loaded — entries at the end are already invisible to readers. Rewrite it to under 140 lines now: keep one line per entry, move detail into topic files, and merge or drop stale entries.
```

Only the content that loads counts toward the limits. YAML frontmatter and block-level HTML comments are stripped before the index is loaded, so they're excluded from the measurement. Before v2.1.211, Claude Code measured the raw file, and frontmatter or comments could trigger this error even when the loaded content fit.

Claude Code delivers the error to Claude after the write rather than printing it as a banner in your terminal, so you may notice it only in the transcript.

When Claude's write brings the file near a limit without crossing it, Claude Code returns a milder reminder to compact the index instead of this error.

**What to do:**

* Let Claude rewrite `MEMORY.md`, or ask it to: keep one line per entry, move detail into topic files, and merge or drop stale entries
* To trim the index yourself, see [Audit and edit your memory](/docs/en/memory#audit-and-edit-your-memory)

### pkill pattern matches the Claude Code process

Claude Code refused a `pkill` or `pkill -f` command in a Bash tool call because its pattern matches the Claude Code process itself. Claude Code refuses on Linux only, after testing the pattern with `pgrep` and finding its own process ID in the result. Before v2.1.214, the command ran on Linux, and a matching pattern killed the Claude Code session mid-turn.

```text theme={null}
pkill: refusing to run — this pattern matches the Claude CLI process (PID 12345). Narrow the pattern, or target your own children with `pkill -P $$ ...`.
```

The refusal appears in the Bash tool result rather than as a banner in your terminal, and Claude usually adjusts the command on its own.

**What to do:**

* Narrow the pattern so it matches only the intended process, for example the full path of the target binary rather than a short substring
* To stop processes started by the current shell, use `pkill -P $$` with the pattern, which limits the match to the shell's own child processes

### Failed to write to a teammate's inbox

Claude Code couldn't write a message to a teammate's mailbox file under `~/.claude/teams/{team-name}/inboxes/`, so the recipient received nothing. The write fails when Claude Code can't create or update the file, for example because the disk is full, the directory isn't writable, or another agent holds the inbox lock for too long. Before v2.1.224, Claude Code reported the message as sent even when the write failed.

The error appears in the sending agent's tool result rather than as a banner in your terminal, and its text tells Claude to try again:

```text theme={null}
Failed to write to researcher's inbox — nothing was sent. Try again, or message the lead.
```

Structured [agent team](/docs/en/agent-teams) protocol messages fail the same way, and the error names the undelivered message: when Claude Code can't write a plan approval, plan rejection, shutdown request, or shutdown rejection, the error reads `Failed to write the <message> to <name>'s inbox — nothing was sent`. The `plan approval` in that list is the lead's decision approving a teammate's plan; the teammate's plan submission is the separate `plan approval request` message. That message and two other protocol messages carry their own message text and consequence:

* `Failed to write the plan approval request to the lead's inbox — plan not submitted; try again`: the teammate's plan never reached the lead, and the teammate stays in plan mode until a resubmission succeeds
* `The permission request could not be delivered to the team lead (mailbox write failed)`: the teammate's permission request never reached the lead, so nobody approved the tool call
* `The confirmation could not be written to team-lead's inbox.`: the shutdown approval itself took effect and the teammate exits; only the confirmation to the lead is missing

When you message a teammate yourself, typing `@name` followed by the message in the lead session, the same failure appears as a notification, `Couldn't write to @name's inbox — message not sent. Try again.`, and Claude Code keeps your text in the prompt box so you can send it again.

**What to do:**

* Ask the sender to resend the message; contention for the inbox lock is transient and clears on retry
* Check free disk space, and check that `~/.claude/teams` and the files under it are writable by your user

### Teammate's agent definition was not restored

Claude messaged a stopped [agent team](/docs/en/agent-teams) teammate, and Claude Code brought it back without re-applying the [subagent definition](/docs/en/agent-teams#use-subagent-definitions-for-teammates) it was spawned from. The notice follows the resume report in the sending agent's tool result and names the reason. When the definition file came from a folder with no saved trust, it reads:

```text wrap theme={null}
Its agent definition was not restored: the folder its definition file came from is not trusted (source: projectSettings), so the teammate is running with the team-essential tools and no custom instructions. To restore it, the user needs to run Claude Code in that folder once and accept the trust dialog (the --debug log names the folder); do not change trust settings on the user's behalf.
```

The check applies to a definition in the `.claude/agents/` directory of the project or of an `--add-dir` directory, and accepting the trust dialog for a parent folder doesn't satisfy it.

**What to do:**

* Run `claude` in the folder the [debug log](/docs/en/debug-your-config) names and accept the trust dialog. The definition is re-applied the next time Claude Code brings the teammate back; you don't need to restart the lead session
* Or set the `hasTrustDialogAccepted` entry to `true` in `~/.claude.json`, using the exact `projects["<path>"]` key the debug log prints

### Only a teammate can approve a shutdown request

Claude Code refused an [agent team](/docs/en/agent-teams) shutdown approval because the session that sent it isn't running as a teammate. Nothing was sent and nothing shut down. The refusal appears in the sending session's tool result:

```text wrap theme={null}
Only a teammate can approve a shutdown request, and this session is not running as one. Nothing was sent. To shut down a teammate, send that teammate a shutdown_request message. The teammate is the one that approves it.
```

**What to do:**

* If the refusal appeared in your lead session, first check whether the teammate has since shut down. The refusal goes back to Claude with the instruction to send a `shutdown_request` instead, and the turn continues. In an interactive lead session, `<name> has shut down.` appears when the teammate approves a shutdown request.
* If the teammate is still running, ask the lead at its prompt to shut the teammate down, for example `Ask the researcher teammate to shut down`. See [Shut down teammates](/docs/en/agent-teams#shut-down-teammates).
* If a former teammate you resumed yourself with `claude --resume` got this refusal, nothing was sent. To end that session, run `/exit` at its prompt.

### A command-line deny rule cannot be handed to a teammate intact

This message means Claude Code didn't start a [split-pane](/docs/en/agent-teams#choose-a-display-mode) teammate in your [agent team](/docs/en/agent-teams). Claude Code passes the lead's command-line deny rules to a split-pane teammate on the teammate's own command line, and stops when the teammate would read one of them differently:

```text wrap theme={null}
The deny rule "<rule>" cannot be handed to a teammate intact, so the teammate was not started. Remove that rule or move it to permissions.deny in settings, then try again.
```

**What to do:**

* Run `/config` in the lead session and set **Teammate mode** to `in-process`. If the row says `overridden` and already shows `in-process`, cycle through the values back to it. Then ask Claude to start the teammate again. An in-process teammate [runs under the lead's live deny rules](/docs/en/agent-teams#permissions).
* Later sessions that take [`teammateMode`](/docs/en/settings-reference#teammatemode) from your user settings start teammates in-process too, because `/config` saves the choice there. To go back to split panes in a later session, set **Teammate mode** to `auto`, `tmux`, or `iterm2`, whichever you used before.

### Message too large for cross-session delivery

Claude's [cross-session message](/docs/en/cross-session-messaging) to another of your sessions on this machine was too long to send. Claude Code refused it, and the receiving session got nothing. The refusal appears in the sending session's tool result, not as a banner in your terminal. It names both sizes and how to make the message fit:

```text wrap theme={null}
Failed to send to api-worker: Message too large for cross-session delivery: the serialized message is 1,203,844 characters and the limit is 1,048,576. Shorten the message text — put bulk content in a file the recipient can read rather than in the message — or split it into smaller messages.
```

Resending the same text fails the same way.

**What to do:**

* Ask Claude to summarize the message, or to put the bulk content in a file and send the file's path
* Ask Claude to split the content across several shorter messages

Before v2.1.235, Claude Code reported an oversized message as sent. The receiving session dropped it unread.

### Too many messages to this session just now

Claude sent a rapid burst of [cross-session messages](/docs/en/cross-session-messaging) to one of your sessions on this machine, and the burst reached what that session's inbox accepts. Claude Code refused the next send, and the receiving session got nothing from it. The refusal appears in the sending session's tool result, not as a banner in your terminal:

```text wrap theme={null}
Failed to send to api-worker: Too many messages to this session just now: 30 were sent recently and more would be dropped by its rate limit, so this one was not sent. Batch what remains into one message, or wait a little before sending more.
```

**What to do:**

* Usually nothing: Claude batches the remaining content into one message, or waits before sending more
* If you prompted the burst yourself, ask Claude to combine what's left into a single message

Before v2.1.236, Claude Code reported these sends as sent. The receiving session dropped them unread.

### Cross-session message was dropped at the recipient session's inbox

Claude sent a [cross-session message](/docs/en/cross-session-messaging) to another of your sessions on this machine, and that session's inbox discarded it before Claude in that session read it. The line names the recipient and, when the recipient gave a reason, adds the reason after a dash:

```text wrap theme={null}
Cross-session message was dropped at the recipient session's inbox (recipient: uds:/tmp/cc-socks/13605.sock) and not delivered — its queue of undelivered peer messages was full. Claude was told not to resend right away.
```

One line can cover several dropped messages. It then starts in the plural, for example `Cross-session messages (12) were dropped`. To find which session an address belongs to, compare it with the [`Peer address` row](/docs/en/cross-session-messaging#the-sessions-inbox-socket) that `/status` shows in each session.

After the dash, the line gives one or more of these reasons:

* `its queue of undelivered peer messages was full`: the recipient already held as many undelivered messages from other sessions as its queue allows
* `you sent faster than that session accepts`: the sending session's messages arrived faster than the recipient accepts from one sender
* `it repeated your previous message`: the message was identical to one the sending session sent this recipient shortly before
* `a relay loop between sessions was cut`: the message continued a long [chain of replies that can be cut off](/docs/en/cross-session-messaging#limitations), such as one that includes a session beyond this machine

**What to do:**

* Assume the recipient never saw the dropped messages. Claude Code tells Claude the same, and tells it to include anything that still matters in one later message instead of resending right away
* If your sessions send each other frequent updates, ask Claude to send fewer, larger messages, such as one report when a session finishes its work
* For `a relay loop between sessions was cut`, type the next instruction into one of the sessions yourself. A message Claude sends in response to your own prompt begins a new chain

Before v2.1.238, the sending session got no report when the recipient's inbox discarded a message.

### Refusing to send a cross-session message

Before Claude Code writes a [cross-session message](/docs/en/cross-session-messaging) to another of your sessions on this machine, it checks that the target session's inbox socket is the endpoint the message was addressed to. When a check fails, Claude Code refuses the send in the sending session, and the target session receives nothing. For a message Claude sends, the refusal appears in the sending session's tool result:

```text theme={null}
Failed to send to api-worker: Refusing to send: reply target is a symlink
```

The text after `Refusing to send:` names the check that failed:

* `reply target is a symlink`: a symbolic link sits at the target session's socket path. Claude Code doesn't deliver through it, because a link there could redirect the message to an endpoint the target session didn't create.
* `cannot vet reply target`: Claude Code couldn't inspect the target path at all, for example because reading it failed with a permission error.

**What to do:**

* Usually nothing: the checks keep a message from reaching an endpoint other than the session it was addressed to, and nothing was sent
* If `reply target is a symlink` repeats for one session, check what created a link at that session's socket path, shown in its `/status` under `Peer address`

### Refusing to read, write, or search a path

Claude Code checks a file path's [permission rules](/docs/en/permissions#read-and-edit), then confirms that resolution again when the tool opens the file or starts the search. When it can't confirm that the path still leads to the location the check approved, Claude Code refuses the operation instead of following it. The refusal appears in the tool result:

```text wrap theme={null}
Refusing to read /path/to/file: its symlink resolution changed after permission was checked (a link on the way now leads somewhere the check did not see). If a link in the working directory is being rewritten concurrently, stop that and retry.
```

Each refusal names its reason, for example:

* `its symlink resolution changed after permission was checked`: a symlink along the path, or at a Grep or Glob search root, was replaced between the permission check and the operation. In a read refusal, the parenthesized phrase names which comparison failed.
* `its parent-directory symlink resolution changed after permission was checked`: a directory the write path passes through no longer resolves to the approved location
* `where it leads on disk could not be determined (a link on the way could not be examined, or the links do not resolve)`: Claude Code couldn't follow the path to a final location on disk, for example because symlinks on it form a loop
* `it is a symbolic link. Write to the link's target path instead`: a symbolic link sits at the requested write location itself, for example a `CLAUDE.md` that is a symlink to `AGENTS.md`; the message directs Claude to the link's target
* `Refusing to write through symlink: <path>. Resolve the symlink and pass the real target path explicitly.`: the same condition caught when another writer opens the file, such as a write to a symlinked `.mcp.json`
* `Refusing to write into symlinked directory: <path>`: the directory that holds the file is itself a symbolic link, for example a project's `.claude/` directory linked to another location
* `a path one of its Read deny rules is written through changed while the search was being prepared. Retry.`: a `Read` deny rule for the search names a path that passes through a symlink, and that link changed while Claude Code was preparing the search
* `it could not be opened (EACCES) — it is unreadable, or is being replaced concurrently.`: the search root exists but couldn't be opened; the parenthesized code is the operating system error
* `its permission check expired before it ran (too many concurrent file operations). Retry.`: Claude Code evicted the approval record under many simultaneous file operations before the tool used it; retrying runs a fresh permission check
* `ripgrep was found only by name on PATH, and a search outside the working directory cannot apply your Read deny rules in that configuration`: Claude Code couldn't resolve the `rg` binary to an absolute path, so it refuses searches outside the working directory rather than run one your deny rules don't cover

**What to do:**

* Usually nothing: the refusal reaches Claude as the tool result, and the refused operation doesn't run
* If a symlink refusal repeats on one path, find what keeps rewriting a link there, such as a build tool or file watcher, or ask Claude to use the file's resolved path instead of the linked one
* If this refusal appears for every file while Claude Code runs on Windows inside an AppContainer or restricted-token sandbox, upgrade to v2.1.265 or later
* If a read refusal appears on macOS for a file that nothing is rewriting, such as a screenshot dragged into the prompt, upgrade to v2.1.273 or later
* For the ripgrep refusal, install ripgrep with your package manager so `rg` resolves to an absolute path on `PATH`, or keep searches under the working directory

Before v2.1.251, Claude Code re-checked a path's resolution only for file writes, so a link replaced after the permission check could redirect a read or search to a different location without a message. Of these, only the parent-directory, through-symlink, and symlinked-directory write refusals appear on earlier versions.

Before v2.1.280, the `where it leads on disk could not be determined` refusal didn't appear.

### The search failed, so this is not a "no matches" result

A [Grep](/docs/en/tools-reference#grep-tool-behavior) or [Glob](/docs/en/tools-reference#glob-tool-behavior) search Claude ran failed before returning any result, so whether matches exist is unknown. The message Claude receives in place of results starts:

```text wrap theme={null}
The search failed, so this is not a "no matches" result: matches may exist. What happened to the search program (ripgrep) is not known, and no results were read. Run the search once more. If it fails again, tell the user that searches are failing.
```

**What to do:**

* **The first time it appears**: nothing. The message asks Claude to search again first.
* **If Claude says searches are failing**: capture ripgrep's error for a bug report:
  1. From your shell, start a session with the same flags as the session where searches failed, plus [`--debug-file claude-debug.log`](/docs/en/cli-reference#cli-flags)
  2. Send Claude the request that led to the failed search
  3. If the search fails again, find the line containing `rg error (signal=` in `claude-debug.log`
  4. Include that line when you [report the problem](#report-an-error)

### Task output swap refused

Claude Code saves each Bash command's output to a file under its temp directory. Every time it opens one of these files, it checks that the path still leads to the file it created, with no symbolic link, extra hard link, or moved directory redirecting it. This message means that check failed, so Claude Code refused the operation rather than write or read output through that path. The message appears in the Bash tool result:

```text wrap theme={null}
task output swap refused (tasks dir moved or linked): /private/tmp/claude-501/-Users-you-my-project/1f0e62dc-4b0a-4f5e-9c2d-8a7b6c5d4e3f/tasks/b7k2f9m3q.output. To recover: restart Claude Code with CLAUDE_CODE_TMPDIR set to a fresh directory; or, if /private/tmp/claude-501/-Users-you-my-project is a stray directory or a symbolic link that should not be there, remove that entry itself (not what it points to) and restart.
```

The parenthesized text names the check that failed. Reasons such as `output symlink was re-pointed`, `output file identity changed`, and `not a regular file` all report the same condition: something at or along the output path is no longer the file Claude Code created. Only some reasons carry a `To recover:` sentence.

If the check fails while a command is still running, Claude Code stops the command, and its result reports:

```text theme={null}
Command killed: its output file was replaced or could no longer be verified
```

**What to do:**

* Upgrade to v2.1.260 or later. Earlier versions sometimes showed this message when no link or moved directory was present
* Restart Claude Code with [`CLAUDE_CODE_TMPDIR`](/docs/en/env-vars) set to a fresh directory
* Or check your project's directory under the Claude Code temp directory, `/private/tmp/claude-501/-Users-you-my-project` in the example message. If that path is a symbolic link, or a directory that shouldn't be there, remove the link or directory itself rather than the link's target, and restart Claude Code
* If the refusal repeats, a process is replacing, linking, or removing entries under Claude Code's temp directory while the session runs. Set [`CLAUDE_CODE_TMPDIR`](/docs/en/env-vars) to a directory nothing else manages and restart

### Disk full or disk quota used up

Free up space, inodes, or disk quota on the volume that holds Claude Code's temporary directory. A line in a command's result starting `Disk full:`, `Disk quota used up:`, or `Nearly out of inodes:` names that directory.

Claude Code saves each Bash and PowerShell command's output to a file under that directory. If it can't create that file because the volume or your quota on it is full, your command doesn't start, and the result Claude reads is:

```text wrap theme={null}
The command was not started: this computer's disk is full (ENOSPC) on the volume holding /tmp/claude-501 (Claude Code's temporary directory), so the file that captures command output could not be created there and nothing ran. Free space on that volume, or restart Claude Code with CLAUDE_CODE_TMPDIR set to a directory on another one, then retry. If this is the user's own computer, tell them before deleting anything to make room.
```

The `Disk full:`, `Disk quota used up:`, and `Nearly out of inodes:` messages follow a command that ran and exited with a nonzero code. For example:

```text wrap theme={null}
Disk full: this computer's volume holding /tmp/claude-501 (Claude Code's temporary directory) has 3 MB free, so whatever this command printed was lost and its own writes may have failed with "No space left on device". Free space on that volume, or restart Claude Code with CLAUDE_CODE_TMPDIR set to a directory on another one, then retry. If this is the user's own computer, tell them before deleting anything to make room.
```

**What to do:**

* On macOS and Linux, run `df -h <dir>` in your shell to see which volume holds the directory and how full it is. `df -i <dir>` shows how many inodes are free. `<dir>` is the directory your message names, as in `df -i /tmp/claude-501`
* **`Disk full: this computer's volume` or `disk is full (ENOSPC)`**: anywhere on that volume, delete files you don't need
* **`Disk quota used up:`, `disk quota is used up (EDQUOT)`, or `Disk full: a test write`**: delete your own files on that volume, even if it still shows free space
* **`Nearly out of inodes:`**: delete many files on that volume. Each takes one inode whatever its size, so their number matters, not their size
* Or restart Claude Code with [`CLAUDE_CODE_TMPDIR`](/docs/en/env-vars) set to a directory on a volume with room
* Then have Claude run the command again

Before v2.1.309, the messages read as follows, and the same steps apply:

* `Your disk quota is full on the filesystem with Claude Code's temp directory <dir> (EDQUOT)`
* `The filesystem with Claude Code's temp directory <dir>, or your disk quota on it, is full (ENOSPC)`
* `Command output was lost: the temp filesystem at <dir> is full` or `... is out of inodes`
* `The command was not started: this computer's disk is full (ENOSPC), so the file that captures command output could not be created. Nothing ran.`, or the same with `(EDQUOT)`. This form names no directory: look on the volume holding your system temp directory, such as `/tmp`, or the directory set in `CLAUDE_CODE_TMPDIR`

Before v2.1.305, a command that Claude Code couldn't start because the disk was full returned only the operating system's error text. That text read, for example, `ENOSPC: no space left on device, open <path>.output`.

### git is not installed on this Mac

This message means a step in Claude Code needed git, and the git it found is Apple's stand-in at `/usr/bin/git`. The developer tools that provide git aren't installed.

Claude Code doesn't start the stand-in and shows this text instead, for example inside a longer message:

```text wrap theme={null}
git is not installed on this Mac. To install it, run xcode-select --install, then try again.
```

**What to do:**

* In Terminal, run `xcode-select --install`, finish the installation it starts, then retry what you were doing in Claude Code

### File is not valid UTF-8

Claude used the Edit, Write, or NotebookEdit tool on a file whose bytes don't decode as UTF-8. Claude Code refused the change. Nothing was written, so the file is as it was.

The message appears in the tool result:

```text wrap theme={null}
File is not valid UTF-8: it uses a legacy encoding such as Windows-1252, Shift-JIS or GBK, it is UTF-8 with damaged or cut-off characters, or it is binary. These tools write UTF-8 (or UTF-16LE behind its byte-order mark) and never convert a file's encoding on their own, so nothing was written. If the file is text, make the change with a shell command that reads and writes it in its own encoding (iconv, or PowerShell Get-Content/Set-Content -Encoding; for damaged UTF-8, a command that works on bytes, such as LC_ALL=C sed) and keeps its other bytes, or ask the user whether to convert it to UTF-8 or repair it first. To replace the whole file with new UTF-8 text anyway, delete it first, then Write it.
```

A file that is meant to be UTF-8 gets this message too when it contains even one invalid byte sequence, because the check covers the file's bytes as a whole.

**What to do:**

* To keep the file in its current encoding, let Claude make the change with a shell command that reads and writes the file in that encoding, as the message tells it to
* To keep editing the file with the Edit tool, convert it to UTF-8, or fix the invalid bytes in a file that is meant to be UTF-8, then ask Claude to make the edit again

Before v2.1.299, Write could replace such a file and save it as UTF-8. Before v2.1.296, Edit and NotebookEdit applied such an edit and saved every byte they couldn't decode as the replacement character `U+FFFD`. On those versions, update Claude Code.

### Refusing to apply edits: a hook is configured for file edits in this session

Claude tried to publish an [artifact](/docs/en/artifacts) with a [one-step update](/docs/en/artifacts#turn-off-one-step-artifact-updates), a small change to the artifact's file included in the publish, and Claude Code refused. Nothing was published and the file is unchanged. The message appears in the Artifact tool result:

```text wrap theme={null}
Refusing to apply edits to <path>: a hook is configured for file edits in this session, so a publish can't apply edits here. Edit the file, then publish it without edits. Nothing was published.
```

Claude Code doesn't allow one-step updates while your session has a [`PreToolUse` hook](/docs/en/hooks#pretooluse) or [mod](/docs/en/plugins/mods/overview) on `Edit` or `Write`.

**What to do:**

* Nothing, if Claude went on to edit the file and publish it
* If Claude stopped at the message, ask Claude to edit the file and publish
* If the message keeps coming back, quit and relaunch Claude Code
* If the message comes back even after a relaunch, [turn off one-step updates](/docs/en/artifacts#turn-off-one-step-artifact-updates)

### The source file is not valid UTF-8 text

Claude tried to publish an [artifact](/docs/en/artifacts) from a file whose bytes don't decode as text, or whose text already contains the replacement character `U+FFFD`, so Claude Code refused the publish before uploading anything. The message appears in the Artifact tool result and names the first position to fix:

```text wrap theme={null}
file_path: the source file is not valid UTF-8 text (first invalid byte at line 12, column 40). It may be saved in another encoding or contain binary data. Rewrite it as UTF-8, then publish again. Nothing was published.

file_path: the source file has the replacement character U+FFFD at line 12, column 40, usually left where an earlier edit or paste lost a character. Replace it with the intended text (in HTML, write an intended U+FFFD as &#xFFFD;), then publish again. Nothing was published.
```

Claude Code decodes the file as UTF-8, or as UTF-16 when it starts with a little-endian UTF-16 byte-order mark. When such a UTF-16 file doesn't decode, the first message names `UTF-16` and still tells you to rewrite the file as UTF-8. When more positions follow the named one, the message adds a count such as `(+2 more)` after the position.

**What to do:**

* Usually nothing: Claude rewrites the file and publishes again
* If the file is one you wrote or exported, save it again as UTF-8, and replace each `U+FFFD` with the character an earlier edit, paste, or conversion lost
* To show an intentional `U+FFFD` on the page, write it as `&#xFFFD;` in the HTML instead of the literal character

Before v2.1.267, Claude Code uploaded such a file without checking it, and the server refused the publish instead.

### Not published: that file is on a network share

Claude tried to publish an [artifact](/docs/en/artifacts) from a file at a path that names a network host:

* On Windows, a `\\server\share` path that isn't under a mapped network drive you passed at launch with [`--add-dir`](/docs/en/cli-reference#cli-flags)
* On macOS or Linux, an automount path such as `/net/<host>/page.html`

Looking up such a path contacts the host it names, and on Windows that contact can send the host your credentials. Claude Code refuses to publish the file and doesn't read it. The refusal appears in the Artifact tool result:

```text theme={null}
Not published: that file is on a network share. Publish a file from this session's folders instead.
```

**What to do:**

* Nothing, if you don't need that exact file: the message tells Claude to publish a file from the session's own folders instead
* To publish that exact file, copy it into a folder on a local disk and ask again
* On Windows, to let Claude publish directly from the share, map it to a drive letter and pass the drive when you start Claude Code. In PowerShell, for example, run `net use Z: \\server\share` and then `claude --add-dir Z:\`. Claude can then publish files from that drive. Adding the drive mid-session with `/add-dir` isn't enough.
* On macOS or Linux, mount the share at a directory such as one under `/mnt` or `/Volumes`, and publish from that path instead of the automount path

### Not published: Claude sent the same content again after a newer version of the artifact turned it away

This red line under an Artifact call means Claude Code stopped a repeated publish: the [artifact](/docs/en/artifacts) wasn't updated, and nothing was written to the file Claude publishes from. You don't need to do anything unless Claude stops without publishing.

Earlier in the session, Claude Code turned a publish away because the artifact had a newer version, for example one that an [editor](/docs/en/artifacts#let-someone-edit-with-you) or another of your sessions published. The line's ending says what Claude has to do next:

```text wrap theme={null}
Not published: Claude sent the same content again after a newer version of the artifact turned it away. Claude needs to work from that newer version first.
Not published: Claude sent the same content again after a newer version of the artifact turned it away. The artifact hasn't changed since, so publishing it once more should go through.
Not published: Claude sent its changes again over the same file after a newer version of the artifact turned them away. Claude needs to work from that newer version first.
Not published: Claude sent its changes again over the same file after a newer version of the artifact turned them away. The artifact hasn't changed since, so publishing once more should go through.
```

**What to do:**

* **Ends with `Claude needs to work from that newer version first`**: if Claude stopped there, ask it to fetch the artifact's current version, merge its changes in, and publish again
* **Ends with `should go through`**: if Claude stopped there, ask it to publish again

### Reading a local file from outside the connected folders in a Cowork session

In a [Cowork](https://claude.com/docs/cowork/overview) session running on your machine in the Claude Desktop app, Claude named a local file for an [artifact](/docs/en/artifacts). Claude Code couldn't confirm that the file is a regular file inside the session's connected folders. Causes include these:

* The path is outside those folders
* The path passes through a symbolic link
* The path is spelled in a way that can name a different file than it appears to

In a session that can't show you an approval card for that file, such as one set to skip all approvals, Claude Code refuses to read it.

The refusal appears in the Artifact tool result; when the file couldn't be examined at all, it names that failure instead:

```text wrap theme={null}
Reading a local file from outside this session's connected folders, or through a link, needs the approval card, and no one can answer it in this Cowork session. Use a plain file inside the connected folders; do not retry this file in this session.

cannot read file_path (ENOENT) — the file could not be examined, and no one can answer the approval card in this Cowork session. Check that the file exists as a plain file inside the connected folders, then retry with that path.
```

**What to do:**

* Usually nothing: the message tells Claude to use a plain file inside the connected folders instead
* To put that exact file in the artifact, copy it into one of the session's connected folders as a regular file, not a symlink, and ask again

### WebFetch cannot fetch localhost

Claude called [WebFetch](/docs/en/tools-reference#webfetch-tool-behavior) with a URL whose hostname has no dot, such as `http://localhost:3000` or a bare intranet name like `http://wiki/`. WebFetch refuses these URLs before making any request:

```text wrap theme={null}
WebFetch cannot fetch localhost or other hostnames without a dot. To reach a local server, use Bash with curl instead.
```

**What to do:**

* Usually nothing: the message points Claude at `curl` through the Bash tool, which can reach local and intranet servers

Before v2.1.268, WebFetch reported these URLs with a generic `Invalid URL` error.

### Claude Code is unable to fetch from a host

WebFetch sends a URL's hostname to `api.anthropic.com` before requesting the page, to check it against Anthropic's domain safety blocklist. This message means the check answered that the hostname can't be fetched:

```text wrap theme={null}
Claude Code is unable to fetch from example.com
```

Claude Code didn't contact the host, because the check runs before the request.

For what the check sends, see [WebFetch domain safety check](/docs/en/data-usage#webfetch-domain-safety-check).

### WebFetch domain safety check failed

Before fetching a URL, WebFetch sends the URL's hostname to `api.anthropic.com` to check it against Anthropic's [domain safety blocklist](/docs/en/data-usage#webfetch-domain-safety-check). If the check can't complete, WebFetch can't confirm that the domain is safe, so it doesn't fetch the page and the tool result carries one of these messages instead:

```text wrap theme={null}
The safety check for domain example.com is rate-limited (too many domain checks from this network; the limit is shared and can stay exhausted for minutes). Do not retry WebFetch in a loop or sleep to wait it out; continue without this page and report that its safety check was rate-limited. A single later attempt is fine; if that is rate-limited too, stop.

Unable to verify if domain example.com is safe to fetch. This may be due to network restrictions or enterprise security policies blocking claude.ai.
```

* `rate-limited`: the check endpoint answered with HTTP `429`. The message tells Claude to continue without the page and to try again at most once later. Claude Code doesn't cache a failed check, so a later fetch of that domain runs the check again. If sessions on your network hit this often, you can skip the check with [`skipWebFetchPreflight: true`](/docs/en/settings-reference#skipwebfetchpreflight) in settings.
* `Unable to verify`: the check request failed, timed out, or got another error status. If your network blocks `api.anthropic.com`, allowlist that domain, or skip the check with [`skipWebFetchPreflight: true`](/docs/en/settings-reference#skipwebfetchpreflight) in settings.

Before v2.1.286, the rate-limited message read `The safety check for domain example.com is temporarily rate-limited (too many domain checks from this network). Retry after about a minute; retrying sooner will fail the same way.`.
Before v2.1.285, a rate-limited check was reported with the `Unable to verify` message instead.

## Background session errors

[Background sessions](/docs/en/agent-view) run without an interactive terminal of their own, so commands that need one behave differently there. These messages appear in the transcript of a background session, in the terminal that attaches to one, in the session or shell you dispatch from, or, for the [worktree-guard entries](#write-or-command-blocked-because-the-path-cannot-be-safely-resolved) below, in any session isolated in a worktree or running a worktree-isolated subagent; where a message is specific to one surface, its entry says so.

### Commands refused in a background session

Commands that open an interactive dialog can't do so while no terminal is attached to a background session. `/install-github-app`, the `/mcp` settings list, and the authentication actions in the MCP server menu respond with a message. For `/install-github-app` and the `/mcp` settings list, the session also appears under **Needs input** in [agent view](/docs/en/agent-view) so you can find it, attach, and run the command again. While a terminal is attached, these commands work normally.

Before v2.1.216, the session didn't appear under **Needs input** after `/install-github-app` or the `/mcp` settings list was refused. In v2.1.213 through v2.1.215, the commands still worked while a terminal was attached, and the refusal message told you to attach and run the command again. From v2.1.208 through v2.1.212, Claude Code refused them even while a terminal was attached, with a message such as `Can't open MCP settings in a background session`; on those versions, run the command from a regular `claude` session instead, or upgrade. Before v2.1.208, they opened their dialog inside the background session. In v2.1.208 only, Claude Code also refused the `/model` picker in a background session, and `/upgrade` printed the upgrade URL instead of opening a browser.

The wording names the command. The `/mcp` settings list reports:

```text theme={null}
Can't open MCP settings while no terminal is attached to this background session. This session now shows "needs input" in agent view — open it and run /mcp to manage servers, or use `/mcp enable|disable|reconnect <server>` to steer without the panel.
```

**What to do:**

* [Attach to the session](/docs/en/agent-view#attach-to-a-session) from agent view and run the command again
* To manage a server without attaching, send `/mcp reconnect <server>`, `/mcp enable <server>`, or `/mcp disable <server>` from the [peek panel](/docs/en/agent-view#peek-and-reply)

### Write or command blocked because the path cannot be safely resolved

Claude addressed a file or working directory through a spelling that the [worktree-isolation guard](/docs/en/agent-view#how-file-edits-are-isolated) can't resolve to one verifiable location. The guard checks writes and command working directories in [any session isolated in a worktree](/docs/en/worktrees#how-claude-code-enforces-isolation), interactive or background, and in [worktree-isolated subagents](/docs/en/worktrees#isolate-subagents-with-worktrees). It resolves symlinks before checking that the operation doesn't reach the shared checkout, and when resolution fails, it blocks the operation rather than letting it land there. The message names the path forms it refuses and how to retry:

```text theme={null}
This write was blocked because the path is spelled in a form that cannot be safely resolved (for example through a symlink storing a raw dot segment, a network-share or device-namespace shape, or an unreadable ancestor directory). If the file is inside the worktree /path/to/worktree, address it by its direct symlink-free path instead.
```

A blocked command reports the same cause for its working directory and ends with `re-run the command from its direct symlink-free path`. Before v2.1.217, the guard compared path spellings without resolving symlinks, so these spellings weren't blocked and a write routed through a symlink could land in the shared checkout.

**What to do:**

* Usually nothing: the full message goes to Claude as a tool error, and Claude retries with the direct path it names. For a blocked file edit, the conversation view shows only a short `Error editing file` line; the full message appears in the transcript view, which you open with `Ctrl+O`. A blocked command prints it in its command output.
* If the block repeats on the same file, the path likely runs through a committed symlink whose target contains `..`, such as `docs/current -> ../README.md`; ask Claude to edit the target file by its real path instead of through the link

### Write or command blocked because the path names a network location

Claude addressed a file or working directory through a path that names a drive that isn't on your machine, a UNC share such as `\\server\share\file` or a `/net` automount path, while the session's checkout is on a local disk. The same [worktree-isolation guard](#write-or-command-blocked-because-the-path-cannot-be-safely-resolved) can't verify that such a path stays out of the shared checkout, so it blocks the operation. Isolating the session in a worktree doesn't lift the block. The message names the form of path to use instead:

```text theme={null}
This write was blocked because the path is network-shaped (a UNC share or /net automount spelling) while this session's checkout is local. Isolating cannot unblock it. If the file is genuinely inside the worktree /path/to/worktree, address it by its local, plainly-spelled path instead.
```

A blocked command reports the same cause for its working directory and ends with `re-run the command from its local, plainly-spelled path`. Before v2.1.217, the guard compared path text only, so addressing a file inside the checkout through a UNC or `/net` path wasn't blocked.

**What to do:**

* Usually nothing: Claude retries with the local spelling the message asks for

### Command blocked by the worktree isolation checks

Claude ran a Bash, [PowerShell](/docs/en/tools-reference#powershell-tool), or [Monitor](/docs/en/tools-reference#monitor-tool) command in a [session isolated in a worktree](/docs/en/worktrees#how-claude-code-enforces-isolation), and Claude Code refused it.

The message says `is isolated in the worktree <path>, but`, followed by the reason, such as git pointed at the main checkout, which the message calls the shared checkout:

```text wrap theme={null}
This session is isolated in the worktree /path/to/worktree, but this command runs git outside it, in the shared checkout or another worktree (/path/to/main-checkout). Refusing to run it — a worktree-isolated session's git commands must stay in its own worktree. Run the equivalent there, without that path.
```

The reasons include:

* The command would run in the main checkout, or in another worktree inside the main checkout. The message says its working directory `resolved to the shared checkout` or `is in a different worktree`.
* A Bash or Monitor command points git at the main checkout, or at another worktree inside the main checkout. The message says the command `runs git outside it`.

**What to do:**

* **A command that would run in the main checkout, or points git there**: nothing. The message tells Claude how to proceed
* If the message contains `verify`, `verified`, `computed at runtime`, or `hands text naming git to a shell`, [update Claude Code](/docs/en/setup#update-claude-code) to v2.1.345 or later. Before v2.1.345, Claude Code also refused a command when it couldn't tell from the command's text where git would run
* To act on the main checkout on purpose, run the command yourself in a terminal outside the session

### This session has no saved transcript

You attached to a session that you [moved to the background](/docs/en/agent-view#from-inside-a-session) with `←` or `/background` and that stopped before it ran a turn of its own. Claude Code couldn't find the conversation you moved it from, so the session has nothing to resume. The message ends with the `claude respawn` command for this session:

```text theme={null}
This session has no saved transcript — it was stopped before its first response finished. If it was backgrounded from another conversation, that one is still intact; `claude respawn <id>` starts this one fresh.
```

**What to do:**

* To start the stopped session fresh, run `claude respawn <id>` with the ID from the message, or press `Enter` twice on its row in agent view
* If the session did finish a response and you still see this refusal on a version before v2.1.214, an unreadable folder in `~/.claude/projects` could make the transcript scan miss the saved conversation; update to v2.1.214 or later, which tolerates unreadable folders during the scan

### This session is running in another terminal

You opened a stopped session's row in [agent view](/docs/en/agent-view), and its saved conversation is already open in another live Claude Code process on this machine, so Claude Code refuses to start a second process that would write to the same transcript. Which message you see depends on [what holds the conversation](/docs/en/agent-view#opening-a-session-says-the-conversation-is-already-open):

```text theme={null}
Can't open — this session is running in another terminal
This conversation is already open in another running Claude session — use that one, or close it and try again
```

* **`this session is running in`**: a process other than a background session has the conversation open, for example a `claude -p` run or a terminal where you resumed it. The row also shows `Open in a terminal`.
* **`already open in another running Claude session`**: another [background session](/docs/en/agent-view#the-supervisor-process) holds it.

**What to do:**

* For `this session is running in`: continue the conversation where it's running. To open the session from agent view, exit the process that has the conversation open or let it finish, and then try again.
* For `already open in another running Claude session`: use that session, or stop it and then try again

Before v2.1.248, only the `already open in another running Claude session` refusal existed: a conversation resumed in a terminal didn't count as open, and opening the row started a second Claude Code process writing to the same conversation.

### This session's saved conversation is no longer on disk

You opened a [background session](/docs/en/agent-view) that ended while the background service was off, and [transcript cleanup](/docs/en/settings-reference#cleanupperioddays) has since removed its saved conversation, for example after the machine was off for weeks. Opening such a row normally [resumes its saved conversation](/docs/en/agent-view#sessions-show-as-failed-after-shutdown). With nothing left to resume, Claude Code refuses rather than re-run the session's original prompt without asking:

```text theme={null}
This session's saved conversation is no longer on disk (it ended while the background service was off, and old transcripts are cleaned up), so there is nothing to resume. `claude rm 7c5dcf5d` removes the row; `claude respawn 7c5dcf5d` runs its original prompt again instead.
```

**What to do:**

* Run `claude rm <id>` to delete the row. When one of the [kept cases](/docs/en/agent-view#what-deleting-a-session-removes) applies, `claude rm` keeps the row and the worktree instead and names the reason
* To run the session's original prompt again as a fresh conversation, run `claude respawn <id>`

Before v2.1.248, opening such a row re-ran the session's original prompt instead of refusing, pulling a weeks-old task back into the foreground.

### Worktree has commits that are not pushed anywhere

You tried to delete a [background session](/docs/en/agent-view#what-deleting-a-session-removes) whose worktree holds commits Claude Code can't confirm are saved elsewhere. `claude rm` says how to proceed:

```text theme={null}
kept 7c5dcf5d — its worktree is still at “/home/you/project/.claude/worktrees/fix-login”
  2 unpushed commits on “claude/fix-login”: a1b2c3d “Fix login flow” and 1 more. They exist on no remote, so deleting the worktree would lose them.
  push them and run 'claude rm 7c5dcf5d' again, or discard the worktree and its commits: claude rm 7c5dcf5d --discard-unpushed a1b2c3d000000000000000000000000000000000@0123456789abcdef0123456789abcdef
```

When Claude Code can't summarize the commits, the detail line reads `The worktree has unpushed commits` instead. In [agent view](/docs/en/agent-view), the session's row shows `not removed` with the same reason.

**What to do:**

* To keep the commits, push them. Once the push puts them on a remote-tracking branch, such as `origin/claude/fix-login`, try deleting the session again.
* If the message offers to discard the commits, first make sure you don't need the worktree, the commits or any uncommitted changes. Then take the step the message gives: press `Ctrl+X` twice on the session's row in agent view, or run the `claude rm <id> --discard-unpushed <commit>@<worktree-id>` command that `claude rm` printed. If Claude Code refuses again, follow the new message.
* When the message says the worktree is also recorded by another finished session, deleting again doesn't discard it: push the commits, then try deleting the session again

Before v2.1.268, `claude rm` put the commit summary on the `kept` line itself. When `claude rm` couldn't summarize the commits, the `kept` line read `worktree has commits that are not pushed anywhere` in place of the summary.

Before v2.1.260, the message didn't name the branch or commits, and there was no discard route. You can still delete the session, losing uncommitted changes but keeping the branch and commits. Run `git worktree remove --force --force <path>` with the path the refusal printed, then `claude rm <id>`. Git needs `--force` twice for a locked worktree.

### Terminal host process died

Each [background session's](/docs/en/agent-view) terminal runs in a host process under the background service, and that process died while the service still held its connection, so the session couldn't be reached.

On Linux and WSL, the background service checks each host process every few seconds, marks the session failed when the process has exited but its connection to the service never closed, and shows the reason on its row in [agent view](/docs/en/agent-view#read-session-state):

```text theme={null}
terminal host process died — press Enter to restart
```

From the shell, `claude attach <id>` restarts a session already marked failed for a dead host, and otherwise prints the cause and exits:

```text theme={null}
Couldn't attach to <id> — This session's terminal host process died (the conversation is saved) — run `claude attach <id>` again to restart it on a fresh host.
```

The conversation is saved either way.

A row running a [shell command](/docs/en/agent-view#run-a-shell-command) instead shows `terminal host process died — its output is gone; the command was not run again`, and `claude attach` prints `This command's terminal host process died — its output is gone and the command was not run again`. Claude Code never reruns the command for you.

**What to do:**

* In agent view, press `Enter` on the failed row; the session restarts on a fresh host process and the conversation resumes
* From the shell, run `claude attach <id>` again. Claude Code prints `Session <id>'s terminal host died — restarting it on a fresh one…` and reopens the session
* You can't restart a shell-command row this way; dispatch the command again to rerun it

Before v2.1.247, a dead host process could pass every liveness check the background service ran, so opening the session showed `opening… · esc to cancel` indefinitely and `claude attach <id>` waited without reporting an error.

### Session isn't responding

You opened a [background session](/docs/en/agent-view) and the background service accepted the open, but no output arrived for about ten seconds, so Claude Code concludes that the process relaying the session's terminal can't deliver output, and ends the attempt instead of waiting.

In agent view, Claude Code offers a restart in the footer:

```text theme={null}
Press enter again to restart this session — it isn't responding (its conversation is saved and resumes).
```

From the shell, `claude attach <id>` prints the cause and exits:

```text theme={null}
Couldn't attach to <id> — Session isn't responding — `claude stop <id>`, then `claude attach <id>` restarts it (the conversation is saved).
```

Claude Code never restarts a row running a [shell command](/docs/en/agent-view#run-a-shell-command) for you, because a restart would run the command again.

**What to do:**

* In agent view, press `Enter` on the same row again. Claude Code stops the unresponsive process and restarts the session, and the conversation resumes. Nothing is stopped without that second press
* From the shell, run `claude stop <id>`, then `claude attach <id>`
* For a shell-command row, press `Ctrl+X` in agent view or run `claude stop <id>` to stop it; dispatch the command again to rerun it

### Session was stopped while the respawn was in flight

You opened a [background session](/docs/en/agent-view) whose process wasn't running, and while Claude Code was restarting it, another Claude Code process stopped it, for example `claude stop` in another terminal. Claude Code keeps the session stopped:

```text theme={null}
Session <id> was stopped while the respawn was in flight
```

Opening a session you just dispatched, while its process is still starting, waits for the process instead. Before v2.1.246, opening it at that moment could stop it and show this message.

**What to do:**

* If you didn't stop the session, open its row again in agent view or run `claude respawn <id>` to restart it
* If you stopped it yourself, nothing remains to do: the session stays stopped

### Session agent no longer available

You resumed a session that was running a [custom agent](/docs/en/sub-agents#invoke-subagents-explicitly), started with `--agent` or the `agent` setting, and Claude Code didn't find an agent by that name. It searches the session's original directory first, when you have [trusted that workspace](/docs/en/permissions#project-allow-rules-and-workspace-trust), then the directory you resume from. The session still resumes, but with the default tools, so the agent's tool restrictions no longer apply:

```text theme={null}
This session was running agent 'code-reviewer', which is no longer available (no agent by that name in /home/you/project). Continuing with the default tools and system prompt — the agent's tool restrictions no longer apply. To restore it, re-create the agent, or resume with an explicit --agent <name>.
```

The warning names only the directories Claude Code searched. Sessions using `--input-format stream-json` don't show it, because the Agent SDK supplies agents after startup.

Claude Code doesn't save the fallback to the session, so the warning repeats on each resume until you act. The built-in `claude` agent doesn't trigger the warning, since falling back to the default toolset changes nothing for it. Before v2.1.216, Claude Code silently continued as the default agent, and the lookup covered only the directory you resumed from, so a project-scoped agent was lost on any resume from another directory.

**What to do:**

* Re-create the agent file at `.claude/agents/<name>.md` in the session's project, or at `~/.claude/agents/<name>.md` for a personal agent, then resume again
* Or resume with `--agent <name>` naming an agent that does exist, to run the session as that agent instead
* If the agent is project-scoped and you haven't trusted the session's original directory, run Claude Code there once, accept the trust dialog, then resume again

### This session restarted after its next /loop wakeup was due

A [self-paced `/loop`](/docs/en/scheduled-tasks#let-claude-choose-the-interval) in a [background session](/docs/en/agent-view) has stopped. The session's process ended while the loop was waiting for its next wakeup, and that wakeup came due before the session's [next process](/docs/en/agent-view#the-supervisor-process) started. The missed wakeup doesn't fire late. The notice says how overdue the wakeup was when the session restarted:

```text theme={null}
This session restarted 12m after its next /loop wakeup was due, so that wakeup will not fire. The loop stays stopped until Claude schedules it again: reply to continue it.
```

Before v2.1.295, the loop stopped in this situation without a notice.

**What to do:**

* To continue the loop, [reply to the session](/docs/en/agent-view#peek-and-reply) and say so, such as `keep the loop running`. Claude reads the notice with your reply and can schedule the next wakeup
* If you're done with the loop, do nothing. It has already stopped

### No LLM gateway: a gateway set in your shell isn't passed to a session opened from another folder

The [background session](/docs/en/agent-view) showing this message isn't using your [LLM gateway](/docs/en/llm-gateway): it didn't get the gateway's address, so its requests fail. The message appears in the conversation in place of Claude's reply, with your session's ID and folder filled in:

```text wrap theme={null}
No LLM gateway: a gateway set in your shell isn't passed to a session opened from another folder. To fix, run `claude respawn abc12345` from ~/project in another terminal where your gateway is set, or set ANTHROPIC_BASE_URL and its API key or token in a settings file's env block.
```

While you're attached to the session, the notice under its prompt shows the short form `No LLM gateway: opened from another folder · respawn from ~/project`.

You dispatched, woke, or restarted the session from a folder other than the one the message names, while `ANTHROPIC_BASE_URL` was set to your gateway. For the cases where a shell-exported gateway does reach a background session, see [LLM gateway](/docs/en/agent-view#llm-gateway).

**What to do:**

* **You used agent view in a project whose settings set the gateway**: put `ANTHROPIC_BASE_URL` and its API key or token in [a settings file's `env` block](/docs/en/llm-gateway-connect#set-in-a-settings-file). Use `~/.claude/settings.json`, or `.claude/settings.local.json` in the session's own project, both of which a respawned session reads. Then run `claude respawn <id>` in your shell from any folder.
* **You exported the gateway in your terminal**: in a terminal where you've exported the gateway variables, `cd` to the folder the message names and run the message's `claude respawn <id>` command. The session restarts from its saved conversation.
  * The gateway reaches the session only when the [supervisor](/docs/en/agent-view#the-supervisor-process) was itself started from a shell that exported the same gateway. If the supervisor wasn't, restart it from that terminal as [Dispatch fails with `Could not resolve authentication method`](/docs/en/agent-view#dispatch-fails-with-could-not-resolve-authentication-method) describes, then run the respawn command again.

Before v2.1.302, a background session in this situation showed a sign-in error such as [`Not logged in · Please run /login`](#not-logged-in) instead, without naming the folder.

### CLAUDE_CODE_PROCESS_WRAPPER launcher errors

[`CLAUDE_CODE_PROCESS_WRAPPER`](/docs/en/corporate-launcher) is set, and its value can't be used, so Claude Code refuses to start the affected process rather than run it without the launcher. Configuration problems are reported with a message that starts with the variable name and states the reason, for example:

```text theme={null}
CLAUDE_CODE_PROCESS_WRAPPER: launcher `/opt/corp/launcher` is not an executable regular file
```

A launcher that starts but exits without replacing itself with Claude Code fails the session it was starting, and the session's row in agent view reports that the launcher `must exec, not daemonize`, followed by anything the launcher printed. A session that can't start or reach the background service because of the launcher reports the launcher problem as the reason inside `Couldn't reach the background service (...)`.

**What to do:**

* Set the variable to the absolute path of an executable that ends by calling `exec "$@"`. See [the launcher contract](/docs/en/corporate-launcher#the-launcher-contract) for the full contract
* Check `/status`, which shows the resolved launch command in its Self-exec entry and warns when the running background service doesn't match it, or run `claude daemon status` from a shell
* After fixing the value in the `env` block of [settings](/docs/en/corporate-launcher#set-up-the-launcher), restart the background service with `claude daemon stop --any` so the next dispatch starts a wrapped one

### EUNKNOWN when starting a background session

Windows refused to start a program with an error code that has no standard name, so the failure surfaces as `EUNKNOWN`. The usual trigger is a software restriction policy, such as Group Policy or AppLocker, blocking the program being started. The error appears when you start a [background session](/docs/en/agent-view) with `/background` or `claude --bg`:

```text theme={null}
Couldn't reach the background service (spawn background service: EUNKNOWN: unknown error, uv_spawn) — run 'claude daemon status'
```

On some accounts the message says `daemon` in place of `background service`.

On an npm installation, an `EUNKNOWN` that appears while `npm install -g @anthropic-ai/claude-code` is replacing the binary has the same cause as [`EACCES` during a reinstall](#eacces-when-starting-a-background-session) and clears when you retry after the install finishes.

Claude Code starts the background service through PowerShell so the service survives closing the terminal, using PowerShell 7 when it's installed and Windows PowerShell 5.1 otherwise. When neither PowerShell can run, Claude Code starts the service directly instead, so a policy that blocks only PowerShell doesn't cause this error.

Before v2.1.212, Claude Code used only Windows PowerShell 5.1 to start the service, so any machine where Group Policy blocked PowerShell 5.1 failed with `Couldn't start the session — EUNKNOWN: unknown error, uv_spawn`, even with PowerShell 7 installed.

**What to do:**

* If the message reads `Couldn't start the session`, upgrade to v2.1.212 or later. On earlier versions you can also run `claude daemon run` in a separate terminal first, then start the background session again. That command runs the background service in the terminal's foreground, so the service lasts only as long as that terminal stays open.
* If an npm install was replacing the binary, wait for it to finish, then start the background session again
* If the error appears on v2.1.212 or later while no npm install is running, check with your Windows administrator whether a restriction policy blocks the Claude Code executable
* If the background service stops when you close the terminal, Claude Code started it without PowerShell. Install PowerShell 7, or ask your administrator to unblock PowerShell, so the service can outlive the terminal.

### EACCES when starting a background session

Claude Code couldn't run its own binary to start the [background service](/docs/en/agent-view#the-supervisor-process) that hosts background sessions. On an npm installation, this usually means `npm install -g @anthropic-ai/claude-code` was replacing the binary at that moment, whether you ran it or the [auto-updater](/docs/en/setup#auto-updates) did. The error appears when you open a session from [agent view](/docs/en/agent-view):

```text theme={null}
Couldn't start the background service: spawn background service: EACCES: permission denied, posix_spawn '/usr/local/lib/node_modules/@anthropic-ai/claude-code/bin/claude'
```

When you start a session with `/background` or `claude --bg`, the same reason appears inside `Couldn't reach the background service (...)`. During the same reinstall window the error can name another code instead, such as `ENOENT` or `ENOEXEC`, or `EUNKNOWN` or `EPERM` on Windows; an `EUNKNOWN` that persists across retries has a [different cause](#eunknown-when-starting-a-background-session).

On an npm installation, Claude Code waits for the reinstall to finish and retries on its own: up to ten seconds, and up to two minutes while an npm install of Claude Code is visibly still running on the machine, which covers another Claude Code process downloading an update. When the install outlasts that wait, the failure names the update instead of the bare error code:

```text theme={null}
Claude Code is being updated by npm on this machine (still not runnable after 2 min, EACCES) — try again when the update finishes
```

Before v2.1.257, the wait stopped at ten seconds in every case, so this error appeared while another Claude Code process was still downloading an update. Before v2.1.246, Claude Code failed at once, without waiting.

**What to do:**

* Wait a few seconds, then open the session or dispatch again. When the message says Claude Code is being updated, retry after the update finishes.
* If the error persists while no npm install is running, your user can't run the installed binary. Check its permissions and its directory's, or reinstall Claude Code.

### Background service exited before it became reachable

The process Claude Code started as the [background service](/docs/en/agent-view#the-supervisor-process) exited before it accepted connections, so Claude Code couldn't open your session. When the service printed an error before exiting, the reason in parentheses gives the exit code or signal and the first line the service printed, which names what stopped it:

```text theme={null}
Couldn't reach the background service (background service exited before it became reachable (exit code N): <the service's first error line>) — run 'claude daemon status'
```

When you open a session from [agent view](/docs/en/agent-view), the same reason follows `Couldn't start the background service`. When the service printed nothing before exiting, the message says `nothing on stderr` instead.

Claude Code reports the failure with the service's error line. Before v2.1.246, the failure surfaced only after a 45-second wait, as `background service did not become reachable within 45s`, without the service's error line.

Two quoted reasons have known causes:

* `Error: claude native binary not installed.`: an npm install was replacing the Claude Code binary at that moment, so the service ran npm's placeholder instead. Retry after the install finishes; if the line persists with no install running, [complete the npm install](/docs/en/troubleshoot-install#native-binary-not-found-after-npm-install). Before v2.1.257, a macOS npm self-update produced this failure on every start during the install window.
* `nothing on stderr` with exit code 1, on every start, on Windows: `daemon.lock` names a process that Claude Code can neither signal nor prove is gone, so each new service concludes another one holds the lock and exits. A lock whose writer Claude Code can prove is gone is replaced on its own and doesn't produce this failure. When the failure repeats on every start, delete `~/.claude/daemon.lock`, then open the session or dispatch again. Before v2.1.257, such a lock blocked every start until you deleted the file.

**What to do:**

* If the message quotes a line, fix what it names, then open the session or dispatch again. The next attempt starts the service again
* Run `claude daemon status` to check whether a service is running now

### Working directory no longer exists when starting a background session

The directory you started a [background session](/docs/en/agent-view) in was removed while the session was starting. Claude Code doesn't start the session, and the message names the missing directory:

```text theme={null}
Couldn't start a background session (working directory no longer exists or is not accessible: /tmp/demo)
```

Before v2.1.257, the session appeared to start and then showed in agent view as a failed row with the same reason.

Before v2.1.281, this message also appeared when the directory was already gone before you started the session. That case reports [`could not be resolved on disk`](#workspace-not-trusted-when-dispatching-a-background-session).

**What to do:**

* Recreate the directory the message names, or dispatch from a directory that exists, then try again

### This forked session could not be started

You [forked a Remote Control session](/docs/en/remote-control#fork-a-session-from-your-browser) from claude.ai, and Claude Code couldn't finish starting the [background session](/docs/en/agent-view) that runs the fork on your machine. This notice appears in the forked session's transcript:

```text theme={null}
This forked session could not be started. Fork the conversation again to retry.
```

The session you forked keeps running.

**What to do:**

* Go back to the session you forked and fork it again once the session is idle

### Workspace not trusted when dispatching a background session

You started or restarted a [background session](/docs/en/agent-view) in a directory you haven't [trusted](/docs/en/permissions#project-allow-rules-and-workspace-trust), and the workspace trust dialog couldn't appear to ask you. Claude Code doesn't start the session:

```text theme={null}
Workspace not trusted. Run `claude` in /path/to/project once and accept the trust prompt, then retry.
```

From a terminal in the session's own directory, the same command shows the trust dialog instead and starts the session once you accept. This message appears where no dialog can, such as in a script, or when you restart a session from a directory other than its own.

Two variants name a different cause:

* **`The home directory is trusted one session at a time`**: the session's directory is your home directory. Claude Code never saves trust for the home directory, so accepting the dialog there in an earlier session doesn't count.
* **`<path> could not be resolved on disk`**: Claude Code couldn't find the session's directory on disk.

Before v2.1.286, on Windows, this message could also appear in a directory you had already trusted, if its trust record was saved with the path in a different letter case. Update to v2.1.286 or later.

**What to do:**

* Run `claude` in the directory the message names and accept the trust dialog, then run the command again
* For the home-directory message, run the command from a terminal in your home directory so the dialog can appear, or start the session from a project directory instead
* For the `could not be resolved on disk` message, recreate the directory, or start a new session from a directory that exists

## Wrapper and IDE errors

These errors come from the program that launched Claude Code for you, such as an IDE extension or an [Agent SDK](/docs/en/agent-sdk/overview) application, rather than from Claude Code itself.

### Subprocess initialization did not complete within 60000ms

This error means a Claude Code process that the [VS Code extension](/docs/en/vs-code) or an Agent SDK application launched didn't report in time that it was ready. The extension or application then stopped it.

In a VS Code conversation the error starts with `Claude Code didn’t finish starting in time`, for example:

```text theme={null}
Claude Code didn’t finish starting in time. The logs show how far it got. Slow plugins, MCP servers, hooks, disks, or network can cause this.
```

In the extension's output logs, on its sign-in screen, and in an Agent SDK application, the error reads differently. It starts with `Subprocess initialization did not complete within` and the time limit, then gives what Claude Code reported, for example:

```text theme={null}
Subprocess initialization did not complete within 60000ms. Claude Code did not answer the initialize request and reported no SessionStart or Setup hook running. Slow plugins, MCP servers, hooks that Claude Code does not report, disks or network can each cause this.
```

**What to do:**

* To try again in VS Code, send a message. If the error appeared while you were signing in, select the sign-in method again instead.
* To see how far Claude Code got, click **Show logs** under a conversation's error, or run **Claude Code: Show Logs** from the Command Palette. Include the entries around the `Subprocess initialization` line when [reporting the problem](https://github.com/anthropics/claude-code/issues).
* To check your network, see [Network configuration](/docs/en/network-config). If the message tells you to check your sign-in or authentication, see [Login and authentication](/docs/en/troubleshoot-install#login-and-authentication).
* If the message says that [SessionStart](/docs/en/hooks#sessionstart) or [Setup](/docs/en/hooks#setup) hooks hadn't finished, [check how long yours run](/docs/en/hooks#debug-hooks). Make a slow hook finish sooner, lower a non-async hook's [`timeout`](/docs/en/hooks#common-fields) field, or [remove the hook](/docs/en/hooks#disable-or-remove-hooks).
* If your Agent SDK application calls [`startup()`](/docs/en/agent-sdk/typescript#startup), set `initializeTimeoutMs` long enough for the whole start, or leave it unset so up to 10 minutes of reported hook time doesn't count.

In VS Code extension v2.1.304 through v2.1.335, a conversation's error started with `Claude Code did not finish starting`. Before VS Code extension v2.1.334, click **View output logs** under a conversation's error to open the logs.

Before VS Code extension v2.1.304 and TypeScript Agent SDK v0.3.304, all hook time counted toward the limit. With the default limit, the message contained `Subprocess initialization did not complete within 60000ms — check authentication and network connectivity`. If you see that wording, update the extension or the SDK.

### Claude Code process exited with code N

The underlying `claude` process exited with a non-zero code. The exit code alone doesn't say what failed: the real error is in the process's own output, which the wrapper appends when it captured any and otherwise keeps in its logs.

```text theme={null}
Error: Claude Code process exited with code 1
```

On Windows, the native build can exit with code `4294967295` right after a turn completes. When that exit lands at a turn boundary, with no message waiting and no background task running, the [VS Code extension](/docs/en/vs-code) closes the session quietly instead of showing this error. Your next message resumes the conversation.

Before v2.1.273, the extension showed the error for that exit at every turn boundary, even though nothing was lost.

**What to do:**

* In VS Code, follow the **Show logs** link shown with the error to see the underlying failure. Before VS Code extension v2.1.334, the link was labeled **View output logs**.
* In an Agent SDK application, catch the error around your message loop. The entries under [CLI process exit](/docs/en/agent-sdk/troubleshooting#cli-process-exit) cover what your code receives in each SDK language.
* Run `claude` in a terminal in the same project. The failure usually reproduces there with its real error message, which you can then look up on this page.
* Run `claude doctor` in a terminal to check the installation and configuration

### Could not locate the Claude CLI on PATH

The [VS Code extension](/docs/en/vs-code) shows this error on Windows when you open Claude Code in the integrated terminal, the terminal's shell is PowerShell, and the extension can't find the installed `claude` executable on PATH. The extension refuses to launch Claude Code until it finds the installed `claude` on PATH.

```text theme={null}
Could not locate the Claude CLI on PATH. You can install it or add it to your system PATH (not only your PowerShell profile), then restart your editor.
```

**What to do:**

* Open a new PowerShell window outside VS Code and run `where.exe claude`. If it doesn't print a path, the CLI isn't on your PATH: add its install directory by following [Verify your PATH](/docs/en/troubleshoot-install#verify-your-path). If it prints a path, the entry comes from your PowerShell profile or from a PATH change VS Code hasn't picked up yet; the next two steps cover those cases.
* Set the PATH entry as a user or system environment variable, not in your PowerShell profile. The extension doesn't run your profile, so a PATH edit that lives only there never reaches it.
* Restart VS Code after changing PATH. The extension checks the PATH that VS Code captured at startup, so a PATH change takes effect only after a restart.

### The Claude Code program for this computer could not be found

The [VS Code extension](/docs/en/vs-code) looked for the copy of Claude Code bundled inside it and found none built for your computer. The message names the build your computer needs:

```text theme={null}
The Claude Code program for this computer, the Linux (linux-x64) build, could not be found.
```

In a conversation, the same error can read:

```text theme={null}
Claude Code couldn’t start. The program for this computer, the Linux (linux-x64) build, couldn’t be found. Try reinstalling the extension.
```

**What to do:**

* If the message says which build the extension holds, you have the extension package for another platform: install the package made for the build the message names
* If the message doesn't say which build the extension holds, reinstall the Claude Code extension from your editor's Extensions view
* In either case, you can instead set [`claudeCode.claudeProcessWrapper`](/docs/en/vs-code-settings#extension-settings) to a separately installed `claude` binary

Before v2.1.290, this appeared as `Unsupported platform: <platform>-<arch>. No compatible Claude Code binary found.`

### The connection to Claude Code ended

The [VS Code extension](/docs/en/vs-code) sent your message to the `claude` process, and the connection ended without an error before the process acknowledged or finished it. The extension can't tell whether the message was processed, so it asks you to send it again:

```text theme={null}
The connection to Claude Code ended. Your message may not have been processed. Send it again.
```

**What to do:**

* Send the message again. The next message starts a fresh `claude` process that resumes the conversation.
* If it repeats, run `claude` in a terminal in the same project. A failure that keeps ending the process usually reproduces there with its real error message.

Before v2.1.336, the message read `The connection to Claude Code ended before this message completed — it may not have been processed, so please send it again.`

### `Sign in again to continue` in the Code tab

When a local, WSL, or SSH session in the Code tab needs a new saved sign-in and you haven't signed in recently, the [Claude Desktop app](/docs/en/desktop) shows this card:

```text theme={null}
Sign in again to continue
```

For these sessions, being asked up to about once a month for each account and organization on each computer is routine, with or without single sign-on (SSO).

**What to do:**

* Click **Sign in again** on the card, then sign in
* If a banner at the top of the Code tab starts with `Sign in again to use Claude Code`, click **Sign in again** on the banner
* If you're asked again within three weeks for these sessions, with the same account and organization on the same computer, [check your version](/docs/en/desktop#check-your-version) of Claude Desktop. If it's older than v5.11492.0, update it:
  * **macOS**: select **Claude > Check for Updates…**
  * **Windows**: select **Help > Check for Updates…**, or update through the Microsoft Store if you installed the app from there
  * **Linux**: [update through apt](/docs/en/desktop-linux#update)
  * **Managed updates**: if your organization [turns off auto-updates](/docs/en/desktop#device-management-policies), ask your administrator for v5.11492.0 or later
* If that continues on v5.11492.0 or later, [contact support](/docs/en/desktop#still-stuck)

If your message starts with `Authentication required`, see [Not logged in](#not-logged-in) instead.

If you see the card in a Remote Control session, see [Trusted Devices](/docs/en/remote-control#trusted-devices), which can ask for a more recent sign-in.

Before Claude Desktop v5.11492.0, the Code tab could lose its saved sign-in when a company proxy or gateway answered its background renewal with a JSON error.

## Rewind warnings and errors

These messages come from a [`/rewind`](/docs/en/checkpointing) code restore. `Restored the code, but skipped N files` is a warning that Claude Code skipped some paths. `No files were restored` is an error that means it restored nothing.

### Restored the code, but skipped files

A `/rewind` code restore skipped one or more tracked paths instead of writing or deleting through them.

```text theme={null}
Restored the code, but skipped 2 files: the tracked path is (or became) a link or other non-regular file, its directory changed since the checkpoint, it is on another computer and the session was resumed, it is behind a link in a folder that sandboxed commands can write, its backup could not be safely read, or a file could not be backed up (files created since may be kept too). Skipped files were left untouched — run with --debug for the paths.
  packages/ui/button.ts
  packages/ui/theme.ts
```

**What to do:**

* If the message doesn't list every skipped path, turn on debug logging with `/debug` before you restore again. Then find each skipped path in the debug log at `~/.claude/debug/<session-id>.txt`.
* To check for links on macOS or Linux, run `find . -type l` for symlinks and `find . -type f -links +1` for hard-linked files
* If the path is or goes through a link you created, such as with a dotfile manager or pnpm, ask Claude to reverse its edits or edit the file yourself
* If you didn't create the link, inspect the path before trusting its contents

### No files were restored

You see this message when a [`/rewind`](/docs/en/checkpointing) code restore fails on at least one file and restores no files.

```text theme={null}
Failed to restore the code:
No files were restored: 1 file failed (backup missing, or the file could not be updated)
```

Claude Code deletes a session's backups in the [retention sweep](/docs/en/claude-directory#cleaned-up-automatically), by default about 30 days after the session last saved one. If you resume a session after that, `/rewind` still lists its checkpoints, but rewinding to one of them can fail with this error. If the message also says `N paths were skipped for link safety`, see [Restored the code, but skipped files](#restored-the-code-but-skipped-files) for those paths.

When you fork a session, for example with [`--fork-session`](/docs/en/cli-reference#cli-flags) or [`/branch`](/docs/en/sessions#branch-a-session), Claude Code copies the original session's backups into the fork. When Claude Code can't copy a backup, for example because the disk is full, that backup is missing in the fork. Rewinding to a checkpoint that needs it can fail with this error.

**What to do:**

* Undo the changes another way: ask Claude to reverse its edits, or restore the files from version control. When the backups are gone, running `/rewind` again fails the same way.
* If Claude Code couldn't write or delete a file after you chose **Restore code**, fix what blocks the write, such as file permissions. Then run `/rewind` again.
* To keep backups longer in future sessions, raise [`cleanupPeriodDays`](/docs/en/settings-reference#cleanupperioddays).

Before v2.1.260, Claude Code silently skipped files whose backups were missing, and the rewind appeared to succeed.

## Session saving warnings

Claude Code shows these warnings on a persistent line below the input box when it isn't saving your session transcript. The session keeps working either way; the warnings tell you the session may be missing from [`--resume`](/docs/en/sessions) later.

### Transcript writes are failing

Claude Code saves the transcript to disk as you work, and its writes to [the transcript file](/docs/en/sessions#where-transcripts-are-stored) are failing. The message names the cause with the underlying error code, for example a full disk:

```text theme={null}
Transcript writes are failing (disk full — ENOSPC) · recent messages may not be saved for resume
```

The warning appears at different points depending on the error:

* On the first failure for conditions that don't clear on their own: a full disk, an exceeded disk quota, a read-only filesystem, a path over the filesystem's length limit, or, on macOS and Linux, a permission error
* After repeated failures spanning at least a minute for most other errors, including permission errors on Windows

Before v2.1.217, Claude Code dropped the failing writes without a warning, and a later `--resume` missing recent messages was the first sign.

**What to do:**

* Fix the condition the error code names: free disk space for `ENOSPC`; raise or clear the quota for `EDQUOT`; restore write access to the transcript location for `EACCES`, `EPERM`, or `EROFS`
* The warning clears on its own at the next successful write
* Messages sent while the warning was showing may still be missing when you resume the session later

### Transcript saving is off because CLAUDE_CODE_SKIP_PROMPT_HISTORY is set

This session started with [`CLAUDE_CODE_SKIP_PROMPT_HISTORY`](/docs/en/env-vars) set, so Claude Code writes no transcript or prompt history for it:

```text theme={null}
Transcript saving is off — CLAUDE_CODE_SKIP_PROMPT_HISTORY is set · --resume will not find this session; if unintended, unset it and restart
```

The variable is an intentional opt-out for ephemeral scripted sessions, but it can also reach a session through a shell profile, a wrapper script, or a parent process that exported it.

**What to do:**

* If you set the variable on purpose, no action is needed; the notice confirms the session won't appear in `--resume`, `--continue`, or up-arrow history
* If you didn't, remove the variable from the shell or script that launches `claude`, then start a new session. Messages from the current session aren't saved retroactively.

### Transcript saving is off because of an inherited CLAUDE_CODE_CHILD_SESSION marker

When you start an interactive session inside another session that has saving turned off, such as a [`claude -p --no-session-persistence`](/docs/en/cli-reference#cli-flags) run, you can see this notice in the new session:

```text theme={null}
Transcript saving is off — inherited CLAUDE_CODE_CHILD_SESSION marker · restart with CLAUDE_CODE_FORCE_SESSION_PERSISTENCE=1 to keep future transcripts
```

**What to do:**

* To keep a copy of this conversation, enter [`/export`](/docs/en/commands#all-commands) in the session
* To save your next session, exit, then start `claude` from your shell with [`CLAUDE_CODE_FORCE_SESSION_PERSISTENCE=1`](/docs/en/env-vars) set

Before v2.1.337, Claude Code didn't save an interactive session that you started inside another one.

## Configuration warnings

To read the full text of a short-form warning that appeared below the prompt, such as `this model isn't recognized`, run [`/notifications`](/docs/en/commands#all-commands) if your session has that command. If `/notifications` omits a warning you saw in an earlier session, run `/status` and look in the **System diagnostics** section.

To find a warning that Claude Code gave at startup in an interactive session, look below the startup banner first, then in the debug log:

* **Row below the startup banner**: some warnings about [permission rules](/docs/en/permissions), such as [`⚠ Deny rule Bsh matches no tool · check for typos`](#matches-no-tool)
* **Debug log**: Claude Code keeps this log only in debug mode. To read the warnings in it, start Claude Code from your shell with `claude --debug-file <path>`, then open the file at that path.

In [non-interactive mode](/docs/en/headless) with text output, outside a [background session](/docs/en/agent-view), look for startup warnings on stderr.

Before v2.1.305, look on stderr in an interactive session as well, including for the permission-rule warnings that now show as rows below the banner.

### Claude Code exited after an unrecoverable interface error

Claude Code prints this message when it exits because its terminal interface hit an error it can't recover from, in either renderer. The second sentence appears only when the error happened while the [fullscreen](/docs/en/fullscreen) renderer was starting:

```text theme={null}
Claude Code exited after an unrecoverable interface error (<error>). It happened while the fullscreen renderer was starting, so the next launch will use the classic renderer (CLAUDE_CODE_DISABLE_ALTERNATE_SCREEN=1 forces that any time).
```

**What to do:**

* Start Claude Code again. To pick the conversation back up, run `claude --resume` in the same directory.
* If the message names the fullscreen renderer, [Fullscreen rendering](/docs/en/fullscreen#fullscreen-renderer-didnt-finish-starting) says what the next launch does, which depends on how you turned fullscreen on, and how to try fullscreen again or keep the classic renderer.

Before v2.1.236, Claude Code exited without printing a message after this kind of error.

### Agent descriptions are over the 15.0k-token limit

This warning and its [short form](#configuration-warnings), `agent descriptions are too long`, mean the combined descriptions of your [subagents](/docs/en/sub-agents) other than the built-in ones exceed an estimated 15,000 tokens. Each agent counts its name plus its `description` frontmatter. Claude Code still loads every agent.

```text theme={null}
Agent descriptions are over the 15.0k-token limit (~16.2k tokens) · ask Claude to trim agent descriptions in .claude/agents/
```

**What to do:**

* Shorten the `description` frontmatter of your agent files, or ask Claude to trim them for you.
* Remove agent files you no longer use.

### Hook needs quotes around a path with a space

This notification in the conversation view means a hook's script didn't run because its path has a space and isn't quoted. That hook is an [`asyncRewake`](/docs/en/hooks#run-hooks-in-the-background) hook in shell form. In its `command`, an interpreter such as `python3` is followed by an unquoted path placeholder, and the resolved path contains a space.

The notification starts with the hook's event name and names the script:

```text theme={null}
Stop hook needs quotes around a path with a space (check.py)
```

**What to do:**

* In the `command` of the hook that runs the script the notification names, wrap the path in double quotes. In a JSON file, write it as `"command": "python3 \"${CLAUDE_PLUGIN_ROOT}/hooks/check.py\""`.

### Instruction file not loaded

This notice in the conversation view of an interactive session means a [memory file](/docs/en/memory#how-claude-md-files-load) that exists wasn't loaded. A read restriction is in force.

```text theme={null}
Instruction file not loaded (a Read deny rule covers it):
path: .claude/rules/shared.md
```

The parenthetical names the reason, for example:

* **`a Read deny rule covers it`**: a `Read` [deny rule](/docs/en/permissions#read-and-edit) matches the file's path as written or where a link on it leads
* **`it's read from outside your working directories, where reads are blocked`**: the file resolves outside the [working directories](/docs/en/settings-reference#permissions-blockreadsoutsideworkingdirectories) while [`permissions.blockReadsOutsideWorkingDirectories`](/docs/en/settings-reference#permissions-blockreadsoutsideworkingdirectories) is on
* **`where it leads couldn't be worked out`**: for example, the file is a link that leads back to itself, directly or through other links

When a subdirectory's own memory file can't be loaded as Claude works with files there, the same lines appear in the conversation during the turn. When more files are withheld than the lines name, a final line counts the rest, such as `and 3 more instruction files not loaded`.

**What to do:**

* Nothing, if the restriction is intended: the session runs without that file's instructions.
* To load a file withheld because `a Read deny rule covers it`, [remove or narrow that rule](/docs/en/permissions#manage-permissions). Then start a new session.
* To load a file withheld because `it's read from outside your working directories, where reads are blocked`, move it or its link target inside the working directories. Then start a new session.
* To load a file withheld because `where it leads couldn't be worked out`, check whether the file is a link that leads back to itself. If it is, point the link at a file that exists or put a regular file in its place. Then start a new session.

Before v2.1.292, the notice named the file at the end of the same line after the reason.

### A skill, command, or workflow wasn't loaded because its name is reserved

A skill folder, a frontmatter `name`, a file or subfolder in `.claude/commands/`, or a [saved workflow](/docs/en/workflows#save-the-workflow-for-reuse) uses the name `anthropic-skills` or a name that starts with `anthropic-skills:`. Claude Code [reserves that name for skills synced from claude.ai](/docs/en/skills#names-reserved-for-synced-skills) and doesn't load that item.

Claude Code shows this warning as a startup notice:

```text theme={null}
Not loaded: rename .claude/skills/anthropic-skills, then restart — its name uses "anthropic-skills", a name reserved for the skills synced from your claude.ai account
```

The notice names what to change for the first item it refused: a folder or file to rename, a `name:` line to edit, or a workflow to rename. When more than one item was refused, the notice ends with a count such as `· 2 more`, and the [debug log](/docs/en/debug-your-config) names each one.

**What to do:**

* Rename the item the notice names, or edit the `name:` line it points to, then restart the session.

Before v2.1.282, Claude Code loaded skills and commands with these names.

### Skill or command name refused

This startup notice means Claude Code refused the name of at least one [skill or custom command](/docs/en/skills), so it didn't load or loaded without its `name` field:

```text theme={null}
1 skill or command name refused: run with --debug to see which ([names]), rename, then restart — a name may not hold hidden, direction-changing or blank-like characters, < or >, or be over 256 characters
```

* **Not loaded**: Claude Code refused the name a skill or command goes by, such as its directory name or a command file's name or subfolder. It's missing from the `/` menu and Claude can't invoke it. Its line in the debug log reads `<name> is not offered`.
* **`name` field ignored**: Claude Code refused a skill's frontmatter `name`. The skill still loads, but the `/` menu doesn't show the `name` value and typing it doesn't invoke the skill. Its line in the debug log reads `<name value> is not shown for <skill>`.

**What to do:**

* Start Claude Code with `claude --debug` from your shell and search the [debug log](/docs/en/debug-your-config) for `[names]`. Each name the notice counts has one line there. The line spells out some hidden characters as codes, such as `\u{200B}` for a zero-width space, so you can see where they are.
* Remove the [characters a skill name can't hold](/docs/en/skills#characters-a-skill-name-cant-hold) by renaming the folder or file or editing the `name:` line, or shorten a name that is over 256 characters. Then restart the session, unless the file is in a directory Claude Code [watches for changes](/docs/en/skills#live-change-detection). For a skill from a plugin you didn't write, ask the plugin's author to rename it.

### Workspace has not been trusted

Claude Code found `permissions.allow` rules or `permissions.additionalDirectories` entries in the project's `.claude/settings.json` or `.claude/settings.local.json` and didn't apply them, because [allow rules from project settings require workspace trust](/docs/en/permissions#project-allow-rules-and-workspace-trust). The count, the setting name, and the file named in the message vary with your configuration. `deny` and `ask` rules aren't affected.

```text theme={null}
Ignoring 2 permissions.allow entries from .claude/settings.local.json: this workspace has not been trusted. Run Claude Code interactively here once and accept the trust dialog, or set projects["/Users/you/project"].hasTrustDialogAccepted: true in /Users/you/.claude.json.
```

**What to do:**

* Run `claude` in the directory and accept the trust dialog. [Project allow rules and workspace trust](/docs/en/permissions#project-allow-rules-and-workspace-trust) says which folder that acceptance covers.
* In [non-interactive mode](/docs/en/headless) with `-p` no dialog is shown. Set the `hasTrustDialogAccepted` entry in `~/.claude.json` using the exact `projects` key the message prints.
* If the message names `.claude/settings.local.json` and you started Claude Code outside a git repository or in your home directory, update to v2.1.200 or later. Versions 2.1.196 through 2.1.199 treated your own `.claude/settings.local.json` as repository-supplied in those workspaces. On v2.1.207 and later, updating isn't enough outside a git repository if you haven't trusted the folder: determining that a folder isn't inside a repository runs git, and Claude Code runs that check only after you accept the trust dialog, so use the first step. Your home directory and any other [configuration home](/docs/en/permissions#project-allow-rules-and-workspace-trust) are exempt and don't wait for the dialog. See [Project allow rules and workspace trust](/docs/en/permissions#project-allow-rules-and-workspace-trust).

### Working directory is a network path

Claude Code doesn't add network paths as working directories. Looking up a network path can contact the host it names, and on Windows that contact can send the host your credentials. Claude Code therefore refuses the path without looking it up.

You see this message when you run `/add-dir` with a network path:

```text theme={null}
\\server\share is a network path, which cannot be added as a working directory. On Windows, map the share to a drive letter and pass it at launch with --add-dir (a drive letter added mid-session does not yet carry remote-read trust).
```

When you pass one at startup instead, with `--add-dir` or in `permissions.additionalDirectories`, Claude Code starts without that directory. In an interactive session you don't see the message at startup, because it goes to the debug log with the other [startup warnings](#configuration-warnings).

Paths that Claude Code refuses this way include:

* UNC shares such as `\\server\share`
* Automount paths such as `/net/<host>`, unless you launched Claude Code from a directory under that host's automount. Reads under that automount still go through the [network path check](/docs/en/permissions#network-paths).
* Local paths that reach a network location through a symbolic link or junction

Mapped drive letters and `\\wsl$` paths don't count as network paths.

**What to do:**

* On Windows, map the share to a drive letter and pass the drive at launch. In PowerShell, for example, run `net use Z: \\server\share` and then `claude --add-dir Z:\`.
* On macOS or Linux, mount the share at a local path and add that path instead.
* If the path is in `permissions.additionalDirectories`, remove it from the settings file that lists it.

Before v2.1.257, Claude Code accepted a reachable network path as a working directory.

### Remote managed settings failed to load

Your session is eligible for [server-managed settings](/docs/en/server-managed-settings), but Claude Code couldn't fetch them or couldn't apply what the server returned, so it shows this warning in interactive sessions and in Claude Desktop's Code tab.

The parenthesized cause names what failed, such as `network error`, `request timed out`, or `authentication rejected (401)`. The cause `no setting in the server response could be applied as written` means the server answered but none of the settings it returned passed [validation](/docs/en/server-managed-settings#invalid-entries-in-delivered-settings). Before v2.1.282, this cause read `server returned invalid settings`.

The rest of the line says which policy the session runs on:

* **Settings cached from an earlier successful fetch**: Claude Code runs the session on that cached policy, except the [withheld environment variables](/docs/en/server-managed-settings#fetch-and-caching-behavior), and the line reads `using cached policy`.
* **No cached settings to apply**: Claude Code runs the session without server-managed settings, and the line reads `no remote policy applied`. For example, the machine hasn't fetched settings yet, or last fetched them more than [24 hours](/docs/en/server-managed-settings#fetch-and-caching-behavior) ago.

In the Code tab, the warning appears as a line in the conversation when you send a message, and a new line appears when the state of the fetch changes. Three related messages appear the same way:

* `Remote managed settings are still loading`: the fetch was still running when the session went ahead
* `Remote managed settings did not load`: the fetch ended without an answer
* `Remote managed settings have now loaded`: the settings loaded after one of these warnings, and the rest of the line says whether a remote policy applies

**What to do:**

* Act on the cause the message names: for a network cause, check that this machine can reach `api.anthropic.com`; for an authentication cause, check your sign-in with `/status`
* For `no setting in the server response could be applied as written`, ask your administrator to correct the settings on the server
* Run `/status` or `claude doctor` for the full diagnostic

Before v2.1.248, Claude Code reported a failed settings fetch only in the debug log.

### Claude Code couldn't load your organization's settings

Your session hasn't started because your organization's settings, including its [server-managed settings](/docs/en/server-managed-settings), have to load first and Claude Code couldn't load them. For example:

```text theme={null}
Claude Code couldn't reach Anthropic to load your organization's settings (could not connect). <Organization name> requires them before a session can start.
```

If the message is in a dialog titled `Claude Code can't start this session yet`, the dialog closes and the session starts as soon as the settings load.

In [non-interactive mode](/docs/en/headless) and in [background sessions](/docs/en/agent-view), Claude Code prints the message and exits with status 1 instead.

**What to do:**

* **`could not connect`, or `the reply came from a network proxy, not Anthropic`**: check your network connection, and on a corporate network ask IT to allow HTTPS to `api.anthropic.com/api/claude_code/policy_limits` and `api.anthropic.com/api/claude_code/settings`. Then select **Retry now**, or run your command again.
* **`timed out`, `Anthropic returned an error`, or `Anthropic asked it to retry shortly`**: let the dialog retry, or run your command again later. Check [status.anthropic.com](https://status.anthropic.com) if it keeps happening.
* **`still loading`, or `couldn't verify your sign-in with Anthropic yet`**: let the dialog retry, or run your command again. If the sign-in message keeps coming back, sign in again by running `claude auth login` in your shell.
* **`Your Claude session has expired`**: the sign-in stored on this machine is no longer valid, so retrying won't help. In the dialog, select **Sign in again** to close Claude Code; then, in your shell, run `claude auth login`, which works even while sessions can't start.
* **`none of the settings the server returned could be applied as written`**: ask your administrator to correct the organization's [server-managed settings](/docs/en/server-managed-settings#invalid-entries-in-delivered-settings), then retry.

### Managed settings were not approved

Your organization's [server-managed settings](/docs/en/server-managed-settings) include settings that need your approval, and you declined the [security approval dialog](/docs/en/server-managed-settings#security-approval-dialogs), so Claude Code exits without applying them:

```text theme={null}
Managed settings were not approved; exiting without applying them.
```

**What to do:**

* Start Claude Code again and approve the dialog to continue under your organization's settings. A declined dialog isn't remembered, so it appears again at the next start.
* If you're unsure about a setting the dialog lists, ask whoever maintains your organization's managed settings before approving

### Managed settings need your approval

Your organization's [server-managed settings](/docs/en/server-managed-settings) include settings that need your approval in the [security approval dialog](/docs/en/server-managed-settings#security-approval-dialogs). The command you ran couldn't read from the keyboard, so it couldn't show that dialog. That can happen when you pipe or redirect its input.

The command stopped before making any changes and printed this message:

```text theme={null}
Your organization's managed settings need your approval, which couldn't be asked for here. Run `claude` in a terminal and approve them, then run this command again.
```

**What to do:**

* Run `claude` in a terminal and approve the settings if the dialog appears, then rerun the command that stopped. Claude Code keeps the approval and the approved settings in your [configuration directory](/docs/en/server-managed-settings#approval-memory).
* If the command that stopped ran as another user or with `CLAUDE_CONFIG_DIR` set, run `claude` the same way so that both use the same directory

### Managed settings block the default model

Your organization's [managed settings](/docs/en/managed-settings) block the model the Default option resolves to and every model it could step down to. A session that would start on the Default option exits at startup instead of running a blocked model. Which message you see depends on the setting that blocks it. When a [`deniedModels`](/docs/en/model-config#block-specific-models-or-versions) list blocks it, the message reads:

```text theme={null}
Claude Code can't start: your organization's managed settings block the default model (claude-opus-5-5) in "deniedModels", and none of the models they allow can be used as the default instead. Ask your administrator to update "deniedModels" or "availableModels".
```

When an `availableModels` list with [`availableModelsMatch`](/docs/en/settings-reference#availablemodelsmatch) set to `"exact"` omits it, the message reads:

```text theme={null}
Claude Code can't start: your organization allows only the models listed in "availableModels", and none of them can be used as the default model (claude-opus-5-5 isn't listed). Ask your administrator to update "availableModels".
```

**What to do:**

* If you administer the settings, add a model your users can run to `availableModels`, or narrow the `deniedModels` entries that block every fallback. [Block specific models or versions](/docs/en/model-config#block-specific-models-or-versions) describes how the Default option steps down
* If you don't administer them, send the message to your administrator. Your own settings files can't widen a managed `availableModels` or `deniedModels` list

### Managed settings don't allow this API provider

Your organization's [managed settings](/docs/en/managed-settings) set an [`allowedProviders`](/docs/en/settings-reference#allowedproviders) list, and the session's API provider isn't on it or the session uses an endpoint that isn't pinned the way that entry requires. Claude Code refuses at startup, before a login, or when the session next contacts the API. The message begins with the permitted providers:

```text theme={null}
Your organization's managed settings allow Claude Code to use: Anthropic API, Amazon Bedrock.
```

When the list is empty, the message reads instead:

```text theme={null}
Your organization's managed settings allow Claude Code to use no API provider at all (allowedProviders is an empty list), so it cannot start on this machine.
```

When every entry is unrecognized, the parenthetical reads `(allowedProviders lists only unrecognized entries)` instead.

**What to do:**

* Follow the message's `To continue:` steps
* If you administer the settings, the message's lines starting `Admins:` name the entry to add or the value to pin, and the [`allowedProviders`](/docs/en/settings-reference#allowedproviders) entry says which source's `env` block can pin it

### MCP server is blocked by enterprise managed policy

You selected **Reconnect** on a server in `/mcp`, or turned a disabled server back on there, and a setting that [restricts MCP servers](/docs/en/managed-mcp) blocks that server. Claude Code refuses to connect it and shows:

```text theme={null}
MCP server <name> is blocked by enterprise managed policy
```

Any of these settings can produce the message:

* A [`deniedMcpServers`](/docs/en/managed-mcp#policy-based-control-with-allowlists-and-denylists) entry that matches the server, including one in your own `~/.claude/settings.json` or the project's `.claude/settings.json`
* An [`allowedMcpServers`](/docs/en/managed-mcp#policy-based-control-with-allowlists-and-denylists) list that the server doesn't match
* [`strictPluginOnlyCustomization`](/docs/en/settings-reference#strictpluginonlycustomization) with `mcp` locked, which blocks servers configured in `~/.claude.json` and `.mcp.json`
* [`disableClaudeAiConnectors`](/docs/en/mcp#disable-claude-ai-connectors), when the server is a claude.ai connector

**What to do:**

* Check your own user and project settings files for one of these settings and change or remove it
* If none of your own settings explains the block, ask your administrator which managed setting blocks the server

Before v2.1.257, **Reconnect** and re-enable in `/mcp` could connect a server that a mid-session policy update blocked.

### MCP server name is reserved

This message names one of your MCP servers, whose name is among those Claude Code reserves, such as the names of its built-in servers:

```text theme={null}
"workspace" is a reserved MCP server name and was not loaded
```

**What to do:**

* Rename the server where you define it, for example from `workspace` to `my-workspace`
* For other reserved names to avoid, see [MCP configuration warnings](/docs/en/mcp#configuration-warnings)

### Managed settings document could not be parsed

Your organization deploys [managed settings](/docs/en/managed-settings), and one of the deployed documents is present but can't be parsed as a JSON object, so Claude Code exits with code 1 at startup instead of running without the policy the document carries. The line names the failed source before the message:

```text theme={null}
/Library/Application Support/ClaudeCode/managed-settings.json: Managed settings document could not be parsed as a JSON object; none of its settings are in effect. Fix or remove it.
```

The source is one of:

* The path of the `managed-settings.json` file or a drop-in file under `managed-settings.d`
* The macOS managed preferences profile, `per-user managed preferences` or `device-level managed preferences`
* The Windows registry value, `Registry: HKLM\SOFTWARE\Policies\ClaudeCode\Settings`

[Find entries Claude Code dropped](/docs/en/managed-settings#find-entries-claude-code-dropped) lists what makes each source unparseable.

Claude Code refuses to start even when another admin source delivers a valid policy. You see this error in interactive sessions, `claude -p`, Agent SDK sessions, [background sessions](/docs/en/agent-view), and most subcommands, `claude doctor` included. The refusal fails closed on purpose: settings in a document Claude Code can't parse can't be enforced, and starting anyway would run sessions without the organization's controls.

A schema problem in a parseable document doesn't produce this error. [Find entries Claude Code dropped](/docs/en/managed-settings#find-entries-claude-code-dropped) covers what Claude Code does with one.

When a `managed-settings.d/` directory exists but can't be listed, Claude Code reports `Managed settings drop-in directory could not be read:` followed by the underlying error instead. [Find entries Claude Code dropped](/docs/en/managed-settings#find-entries-claude-code-dropped) covers when a read failure exits at startup.

**What to do:**

* If you administer the machine, fix the named document so it parses as a JSON object, or remove the file, profile, or registry value. An empty `managed-settings.json` counts as `{}` and doesn't block launch.
* If you don't, ask your administrator to fix the deployed document. Nothing in your own settings files causes or clears this error.

### Unable to read managed policy settings

Your organization deploys [managed settings](/docs/en/managed-settings), and one of the deployed sources exists but couldn't be read, for a reason such as an I/O error rather than the operating system denying the read. With no other admin source supplying a policy, Claude Code exits at startup rather than run without the policy the source may carry:

```text theme={null}
Unable to read managed policy settings.
This machine may require organization login enforcement, but the policy file failed to load.
Contact your administrator.

Detail: <source>: <reason>
```

In the same state, sign-in flows, API requests from a session that is already running, and the [`claude gateway`](/docs/en/claude-apps-gateway) server are refused with a variant of the first line that names [`allowedProviders`](/docs/en/settings-reference#allowedproviders).

A read that the operating system denied, such as on a root-only file, doesn't produce this exit: [the session starts without that source's policies](/docs/en/managed-settings#find-entries-claude-code-dropped). For a source that can't be parsed, Claude Code exits with [a different message naming the source](#managed-settings-document-could-not-be-parsed).

**What to do:**

* If your message says `Reading them timed out` or `The read did not finish`, try again, and contact your administrator if it keeps happening. On macOS, you can see a timeout such as `plutil timed out after 5 seconds` with a valid [managed preferences profile](/docs/en/managed-settings#choose-a-delivery-mechanism)
* Otherwise:
  * If you administer the machine, fix the problem that the `Detail:` line names so the deployed source can be read, or remove the source
  * If you don't, send the message to your administrator

Before v2.1.321, `plutil did not finish converting it` on the `Detail:` line can mean that Claude Code timed out reading a valid profile. Update to v2.1.321 or later, which names the cause and reads the profile a second time after a timeout.

Before v2.1.285, only sessions signed in with claude.ai or Claude Console credentials exited with this message, and a read that the operating system denied produced it too.

### Managed settings contain invalid entries, including PreToolUse/PermissionRequest hooks that are NOT loaded

This stderr block from a `-p` run means that a [managed settings](/docs/en/managed-settings) source holds a hook entry Claude Code can't load. That hook doesn't run, and when a line lists the source's `hooks` field as ignored, none of that source's hooks run.

Each line names the source, the field when there is one, and the problem, such as an unknown hook `type` or a hook declared outside the `hooks` key:

```text theme={null}
Managed settings contain invalid entries, including PreToolUse/PermissionRequest hooks that are NOT loaded; fix or remove each entry:
  <source> (<field>): <message>
```

**What to do:**

* If you administer the source, fix or remove each entry the block lists. [Hook configuration](/docs/en/hooks#configuration) shows the shape Claude Code expects under `hooks`.
* If a line's source is `parent managed settings`, the application that launched Claude Code passed that entry in as [parent settings](/docs/en/managed-settings#parent-settings-from-embedding-hosts), so report it to that application's developer
* Otherwise, send the block to your administrator

Before v2.1.300, a `-p` run listed this case under the `Managed settings failed to load; policies from the failed source are NOT in effect:` header.

### otelHeadersHelper failed

Claude Code shows this warning as a notification in the terminal interface, once per interactive session, when the [`otelHeadersHelper`](/docs/en/settings-reference#otelheadershelper) script fails or prints output that doesn't meet the [script requirements](/docs/en/monitoring-usage#script-requirements).

While the script keeps failing, exports fail and your telemetry backend receives nothing from the session.

The text after `See /status:` says what failed, such as the script's exit code followed by its error output:

```text theme={null}
otelHeadersHelper failed; telemetry is not being exported. See /status: exited 1: token service unreachable
```

**What to do:**

* Run `/status` to read the failure detail.
* Fix the script so it exits 0 within 30 seconds and prints a JSON object of string header values on stdout. See [script requirements](/docs/en/monitoring-usage#script-requirements).
* If your organization deploys the script through [managed settings](/docs/en/managed-settings), ask whoever maintains them to fix it.

In [non-interactive mode](/docs/en/headless) with `-p`, the same failure appears on stderr as `otelHeadersHelper failed (OpenTelemetry export headers unavailable): <error>` instead.

### headersHelper not run

Claude Code connected an MCP server with its static `headers` alone and skipped the server's [`headersHelper`](/docs/en/mcp#use-dynamic-headers-for-custom-authentication), because the helper is a shell command and the folder has no saved trust. A folder gets saved trust when you set its entry in `~/.claude.json` by hand or, outside your home directory, when you accept the trust dialog for it in an interactive session. See [Trust a folder before its headersHelper runs](/docs/en/mcp#trust-a-folder-before-its-headershelper-runs) for which servers this check applies to.

Claude Code writes this line in [non-interactive mode](/docs/en/headless) only, once per server. In an interactive session it writes the same refusal to the debug log instead.

```text theme={null}
MCP server 'internal-api': headersHelper not run — this workspace has no persisted trust; accept the trust dialog here once interactively, or set projects["/Users/you/project"].hasTrustDialogAccepted in /Users/you/.claude.json.
```

The `projects` key the message prints is the folder [Project allow rules and workspace trust](/docs/en/permissions#project-allow-rules-and-workspace-trust) says Claude Code keys the trust on. Accepting the trust dialog for a parent folder doesn't satisfy the check, and a `-p` or SDK session doesn't satisfy it either.

**What to do:**

* Run `claude` in the folder the message names, accept the trust dialog, then run your `-p` or SDK command again
* Set the `hasTrustDialogAccepted` entry in `~/.claude.json` yourself, using the exact `projects` key the message prints
* If you started the session in your home directory, work from a project directory you have trusted. When you accept the trust dialog in your home directory, Claude Code holds that trust for the current session only.

### Malformed Tool(content) rule

A [permission rule](/docs/en/permissions#permission-rule-syntax) in one of your settings files doesn't have the shape `Tool` or `Tool(content)`, for example because text follows the closing parenthesis or one of the parentheses is missing. Claude Code skips the rule and lists it in the invalid-settings dialog when an interactive session starts, and in [`claude doctor`](/docs/en/debug-your-config#check-resolved-settings) output:

```text theme={null}
Invalid permission rule "Bash(ls) x" was skipped: Malformed Tool(content) rule. Rules take the form Tool or Tool(content) and must end at the closing ")"; parentheses inside the content are literal
```

**What to do:**

* In the settings file listed with the message, rewrite the rule so it ends at its closing parenthesis, for example `Bash(ls *)` in place of `Bash(ls) x`
* Leave parentheses inside the content as they are. They're literal, so a rule such as `Edit(./Finance (2024)/**)` is valid without escaping

Before v2.1.260, Claude Code reported a rule with unmatched parentheses as `Mismatched parentheses`.

### Matches no tool · check for typos

This row below the startup banner names a deny or ask [permission rule](/docs/en/permissions) whose tool name Claude Code doesn't recognize, so the rule doesn't apply to the tool you meant. A deny rule written as `Bsh` isn't applied to Bash, and neither is one that uses the label a tool shows in the transcript instead of its canonical name. The row repeats the rule as you wrote it:

```text theme={null}
⚠ Deny rule Bsh matches no tool · check for typos
```

In [non-interactive mode](/docs/en/headless) with text output, Claude Code prints the warning on stderr in its longer form instead:

```text theme={null}
Permission deny rule "Bsh" matches no known tool — check for typos.
```

**What to do:**

* Correct the tool name in the rule, for example `Bash` in place of `Bsh`. Look up canonical names in the [tools reference](/docs/en/tools-reference).
* To find where the rule is defined, run `/permissions` in the session and select the rule. Its details say where it comes from, such as `From project local settings`, or `From CLI argument` for a `--disallowedTools` value.
* If the details read `From enterprise managed settings`, forward the row to whoever maintains your [managed settings](/docs/en/managed-settings), since you can't change that rule yourself.

In a [background session](/docs/en/agent-view) or with `--output-format json` or `stream-json`, Claude Code writes the warning to the debug log instead of stderr. Run with `--debug` to capture it at `~/.claude/debug/<session-id>.txt`.

Before v2.1.305, an interactive session printed the longer form on stderr at startup instead of showing the row.

### Is not matched by file permission checks

Claude Code found a `Write`, `NotebookEdit`, `MultiEdit`, or `Glob` [permission rule](/docs/en/permissions#read-and-edit) with a path in one of your [settings files](/docs/en/settings#where-settings-live), in [managed settings](/docs/en/managed-settings), or in a `--allowedTools`, `--disallowedTools`, or `--settings` flag value. It checks file permissions against `Edit` and `Read` rules only, so it never consults a path rule that names one of the other file tools. It keeps the rule and changes nothing else.

* **Interactive session**: the full warning goes to the [debug log](#configuration-warnings), and a deny or ask rule of this shape also shows as this row below the startup banner:

  ```text theme={null}
  ⚠ Deny rule Write(docs/**) never matches · use Edit(docs/**)
  ```

  An allow rule of this shape gets no row. To find where the rule is defined, run `/permissions` in the session and select the rule.
* **[Non-interactive mode](/docs/en/headless) with text output**: the full warning on stderr names the rule, its source in parentheses, and the replacement to write:

  ```text theme={null}
  Permission deny rule (.claude/settings.json): Write(docs/**) is not matched by file permission checks — only Edit(path) rules are. Use Edit(docs/**) instead (Edit rules cover all file-editing tools).
  ```
* **[Background session](/docs/en/agent-view), or `--output-format json` or `stream-json`**: the full warning goes to the debug log instead of stderr, so machine-read output stays clean. Run with `--debug` to capture it at `~/.claude/debug/<session-id>.txt`.

**What to do:**

* Replace `Write(path)`, `NotebookEdit(path)`, and legacy `MultiEdit(path)` rules with `Edit(path)`. `Edit` rules cover all file-editing tools.
* Except in `--allowedTools`, where Claude Code accepts a `Glob` rule without warning, replace `Glob(path)` rules with `Read(path)`.
* Fix the rule at its source, which the full warning names in parentheses: a settings file path, or the flag itself for `--allowed-tools` and `--disallowed-tools`. A `claude-settings-<hash>.json` path that doesn't exist on disk stands for an inline `--settings` value. Fix the JSON you pass to that flag.
* Leave bare tool-name rules such as `Write` or `Glob` alone. Claude Code matches them at the [tool level](/docs/en/permissions#match-all-uses-of-a-tool) and doesn't warn about them.
* For a rule from managed settings, the full warning's parentheses read `managed policy settings` and the rule's details in `/permissions` read `From enterprise managed settings`. Forward that warning to whoever maintains your managed settings, since you can't clear it yourself.

Before v2.1.210, Claude Code accepted these rules without a warning. Before v2.1.305, an interactive session printed the full warning on stderr.

### Has a wildcard before the rest of the command

Claude Code found a `Bash` allow rule whose `*` comes before a later word that determines which command it is, such as `Bash(git * main)` or `Bash(git -C * status *)`, in one of your [settings files](/docs/en/settings#where-settings-live), in [managed settings](/docs/en/managed-settings), or in an `--allowedTools` or `--settings` flag value. The `*` matches any text, including options inserted at that position: `Bash(git * main)` also approves `git -c core.fsmonitor=<script> diff main`, where `-c` makes git run a program the command names. [Wildcard patterns](/docs/en/permissions#wildcard-patterns) shows the matching rules.

The warning exists so you can narrow a rule whose wildcard is broader than you intended. Claude Code keeps the rule and changes nothing about how it matches. In [non-interactive mode](/docs/en/headless) with text output, the warning on stderr names the rule and its source in parentheses:

```text theme={null}
Permission allow rule (.claude/settings.json): Bash(git -C * status *) has a wildcard before the rest of the command, so it also matches any options inserted at that position and approves them without a prompt. For git, options such as -c and --exec-path can run arbitrary commands. Replace that * with the exact value you mean, or only use * after the subcommand (for example Bash(git status *)).
```

In an interactive session, the full warning goes to the [debug log](#configuration-warnings) and the rule shows as this row below the startup banner:

```text theme={null}
⚠ Allow rule Bash(git -C * status *) allows any option at its * · use an exact value
```

To find where the rule is defined, run `/permissions` in the session and select the rule.

**What to do:**

* Replace the `*` before the subcommand with the exact value you mean: `Bash(git checkout main)` in place of `Bash(git * main)`.
* Move every `*` after the subcommand: `Bash(git status *)` in place of `Bash(git -C * status *)`. Write one rule per subcommand you want to allow.
* Fix the rule at its source, which the full warning names in parentheses: a settings file path, or the `--allowed-tools` flag itself. A `claude-settings-<hash>.json` path that doesn't exist on disk stands for an inline `--settings` value. Fix the JSON you pass to that flag.
* For a rule from managed settings, the full warning's parentheses read `managed policy settings` and the rule's details in `/permissions` read `From enterprise managed settings`. Forward that warning to whoever maintains your managed settings, since you can't clear it yourself.

In a [background session](/docs/en/agent-view) or with `--output-format json` or `stream-json`, Claude Code writes the warning to the debug log instead of stderr, so machine-read output stays clean. Run with `--debug` to capture it at `~/.claude/debug/<session-id>.txt`. Before v2.1.246, Claude Code accepted these rules without a warning.

Before v2.1.305, an interactive session printed the full warning on stderr instead of showing a row.

### Denying Bash also turns off the PowerShell tool

You removed the whole Bash tool, for example with `--disallowedTools Bash` or with a bare `Bash` or `Bash(*)` [deny rule](/docs/en/permissions#match-all-uses-of-a-tool) in one of your settings files. On Windows with Git Bash installed, [denying Bash also turns the PowerShell tool off](/docs/en/tools-reference#bash-deny-rules-also-turn-off-the-powershell-tool), so the session starts with no shell tool.

In [non-interactive mode](/docs/en/headless) with text output, Claude Code prints this warning on stderr at startup, and an interactive session writes it only to the [debug log](#configuration-warnings):

```text theme={null}
Denying Bash also turns off the PowerShell tool, so Claude has neither. To use PowerShell, set CLAUDE_CODE_USE_POWERSHELL_TOOL=1.
```

**What to do:**

* To have Claude use PowerShell, set [`CLAUDE_CODE_USE_POWERSHELL_TOOL`](/docs/en/env-vars) to `1` in your environment or in the `env` block of a settings file, as [Enable the PowerShell tool](/docs/en/tools-reference#enable-the-powershell-tool) shows. The PowerShell tool then stays on alongside your Bash deny rule.
* To block particular commands instead of the whole tool, replace the bare `Bash` entry with scoped rules such as `Bash(git push *)` in the same settings file or flag. Claude keeps the Bash tool, and the PowerShell tool stays off until you also set the variable or add a scoped [`PowerShell` permission rule](/docs/en/permissions#powershell).

In a [background session](/docs/en/agent-view) or with `--output-format json` or `stream-json`, Claude Code writes the warning to the debug log instead of stderr. Run with `--debug` to capture it at `~/.claude/debug/<session-id>.txt`. Before v2.1.287, Claude Code turned the PowerShell tool off the same way without printing a warning.

Before v2.1.305, an interactive session printed the warning on stderr at startup too.

### crossSessionInbound must be one of accept, hold, refuse

A settings file sets [`crossSessionInbound`](/docs/en/settings-reference#crosssessioninbound) to a value Claude Code doesn't recognize, such as the typo `"reject"`. The warning's second sentence depends on which file holds the value; in a user, project, local, or `--settings` file it reads:

```text theme={null}
"crossSessionInbound" must be one of "accept", "hold", "refuse"; received "reject". This value was ignored. While it is present, cross-session messages can be held for your approval. Set it to one of the values above.
```

In [managed settings](/docs/en/managed-settings), Claude Code treats the unrecognized value as `refuse`, the most restrictive value, and the warning says cross-session messages are turned away until an administrator fixes it. For how the hold combines with values in your other settings files, see [`crossSessionInbound`](/docs/en/settings-reference#crosssessioninbound).

**What to do:**

* Set the key to `"accept"`, `"hold"`, or `"refuse"`, or remove it
* When the warning names managed settings, ask the administrator to fix the value

Before v2.1.248, Claude Code ignored an unrecognized value without warning.

### ANTHROPIC_FOUNDRY_RESOURCE must be a Foundry resource name

You set [`ANTHROPIC_FOUNDRY_RESOURCE`](/docs/en/env-vars) to something other than a bare [Microsoft Foundry](/docs/en/microsoft-foundry) resource name, such as the endpoint URL or its host name. Claude Code refused the value before sending a request. The message appears in place of Claude's reply, not as a startup warning:

```text theme={null}
API Error: ANTHROPIC_FOUNDRY_RESOURCE must be a Foundry resource name (2-64 letters, digits and hyphens, not starting or ending with a hyphen, such as my-resource), not a URL or host name. To use a full URL, set ANTHROPIC_FOUNDRY_BASE_URL instead.
```

**What to do:**

* Set `ANTHROPIC_FOUNDRY_RESOURCE` to the resource name alone and restart Claude Code. For the endpoint `https://my-resource.services.ai.azure.com/anthropic`, the name is `my-resource`.
* To give the full endpoint URL instead, set [`ANTHROPIC_FOUNDRY_BASE_URL`](/docs/en/env-vars) to the URL and remove `ANTHROPIC_FOUNDRY_RESOURCE`, then restart Claude Code. Claude Code accepts only one of the two variables.

### The 200K limit isn't enforced

You set [`CLAUDE_CODE_DISABLE_1M_CONTEXT=1`](/docs/en/env-vars), which normally makes [auto-compaction](/docs/en/model-config#default-auto-compact-thresholds) hold sessions on 1M-context models to a 200K window, but no compaction threshold caps this session at or below 200K, so the conversation can grow past it.

```text theme={null}
CLAUDE_CODE_DISABLE_1M_CONTEXT is set, but the 200K limit isn't enforced for <model>, so this session can grow past it. To enforce it, set CLAUDE_CODE_AUTO_COMPACT_WINDOW=200000 (or the autoCompactWindow setting).
```

Claude Code enforces the 200K limit on its own for every model it recognizes as having a native 1M window, and for model IDs it doesn't recognize it compacts at the window it assumes. The warning appears when other configuration defeats that enforcement:

* The model ID isn't one Claude Code recognizes, such as an [LLM gateway](/docs/en/llm-gateway) alias, and you set [`CLAUDE_CODE_DISABLE_UNKNOWN_MODEL_WINDOW_ENFORCEMENT=1`](/docs/en/env-vars) or raised the assumed window past 200K with [`CLAUDE_CODE_MAX_CONTEXT_TOKENS`](/docs/en/env-vars). In this case the message also offers `or update to a Claude Code version that recognizes <model>` as a remedy.
* A `context-1m` beta requested through [`ANTHROPIC_BETAS`](/docs/en/env-vars) or the [`--betas`](/docs/en/cli-reference#cli-flags) flag still asks the API for the 1M window on a model that accepts that beta, while nothing compacts the session at 200K

**What to do:**

* Set [`CLAUDE_CODE_AUTO_COMPACT_WINDOW=200000`](/docs/en/env-vars), or the [`autoCompactWindow`](/docs/en/settings-reference#autocompactwindow) setting to `200000`, so auto-compaction compacts at the 200K boundary
* If the message names a model ID this version doesn't recognize, run `claude update`. A version that recognizes the ID as a 1M-context model enforces the limit without further configuration.
* If you want the session to use the model's full window instead, unset `CLAUDE_CODE_DISABLE_1M_CONTEXT`; the warning reports only that the 200K limit isn't enforced

In [non-interactive mode](/docs/en/headless) with text output, this warning appears on stderr. In an interactive session, a [background session](/docs/en/agent-view), or with `--output-format json` or `stream-json`, it goes to the debug log instead. Run with `--debug` to capture it at `~/.claude/debug/<session-id>.txt`.

Before v2.1.305, an interactive session printed the warning on stderr at startup.

### Unrecognized model ID on a request

Claude Code sent a request for a model ID that your Claude Code version doesn't recognize, and found no [`modelOverrides`](/docs/en/model-config#override-model-ids-per-version) entry that maps that ID to a model it does recognize. Claude Code still sends the request with the ID as you configured it.

```text theme={null}
[claude-code:unrecognized_model] {"model":"my-proxy-model","query_source":"sdk"}
```

In a script or harness that reads stderr, match on the `[claude-code:unrecognized_model]` prefix. After the prefix and one space, Claude Code writes a one-line JSON object. Claude Code can add fields to it in a later version, so ignore any field you don't expect. It writes at least these two:

* `model`: the model string as you configured it
* `query_source`: the request path that used the model. For example, the value is `sdk` for the main conversation of a `-p` run and starts with `agent:` for a subagent.

Claude Code writes the line to one of two places, depending on how you run it:

* In [non-interactive mode](/docs/en/headless) with `-p`, Claude Code writes it to stderr under every `--output-format`, so you can parse stdout without filtering the line out
* In an interactive session or a [background session](/docs/en/agent-view), Claude Code writes it to the debug log instead; run with `--debug` to capture it at `~/.claude/debug/<session-id>.txt`

Claude Code writes the line once per model ID per process. It writes a separate line for each further unrecognized ID, such as one that a [subagent](/docs/en/sub-agents#choose-a-model) or [background functionality](/docs/en/model-config#environment-variables) uses.

Claude Code doesn't write the line for provider IDs it resolves to a model it recognizes, such as Amazon Bedrock `us.anthropic.claude-...` IDs, Google Cloud's Agent Platform IDs with an `@` version suffix, and Microsoft Foundry deployment names that contain a Claude model ID. Claude Code checks the model behind an Amazon Bedrock [application inference profile ARN](/docs/en/amazon-bedrock#map-each-model-version-to-an-inference-profile) rather than the ARN itself. It writes no line for an ARN it can't resolve, such as a mistyped one.

**What to do:**

* If you set the ID on purpose, such as an [LLM gateway](/docs/en/llm-gateway) alias, add a [`modelOverrides`](/docs/en/model-config#override-model-ids-per-version) entry to your [settings file](/docs/en/settings#where-settings-live) with the ID as its value. Use an Anthropic model ID as the key, not a family alias such as `opus`. For `my-proxy-model` from the example line, add this entry:

  ```json theme={null}
  {
    "modelOverrides": {
      "claude-opus-4-6": "my-proxy-model"
    }
  }
  ```

  Claude Code then treats `my-proxy-model` as `claude-opus-4-6` and stops writing the line.

* If the ID names a model newer than your Claude Code version, run `claude update`

* If the ID is a typo, fix it in whichever of the [places you can set a model](/docs/en/model-config#setting-your-model) or [alias variables](/docs/en/model-config#environment-variables) holds it. If `query_source` starts with `agent:`, fix it where you set the [subagent's model](/docs/en/sub-agents#choose-a-model) instead.

Before v2.1.233, Claude Code wrote no line when it sent a request for a model ID it didn't recognize.

### Sandbox allow entries are ignored under a managed lock

This warning in `/status` and `claude doctor` means managed settings set [`allowManagedReadPathsOnly`](/docs/en/settings-reference#sandbox-filesystem-allowmanagedreadpathsonly) or [`allowManagedDomainsOnly`](/docs/en/settings-reference#sandbox-network-allowmanageddomainsonly), so the [`allowRead`](/docs/en/settings-reference#sandbox-filesystem-allowread) or [`allowedDomains`](/docs/en/settings-reference#sandbox-network-alloweddomains) entries in the file it names don't apply:

```text wrap theme={null}
sandbox.filesystem.allowRead is ignored — managed settings set allowManagedReadPathsOnly, so only allowRead paths from managed settings are honored. The 3 entries in /home/you/.claude/settings.json will NOT apply (see https://code.claude.com/docs/en/settings#sandbox-settings).
```

For the network lock, the warning names `sandbox.network.allowedDomains` and `allowManagedDomainsOnly`, and says `only allowed domains (and WebFetch domain rules) from managed settings are honored`.

**What to do:**

* You don't have to act on the warning
* If you need those paths or domains and your organization's managed settings set the lock, ask your administrator to add them to those settings. The warning stays until you also remove the entries from the named file.
* To clear the warning, remove the entries from the named file. For a file you share, such as a project's `.claude/settings.json`, you can leave the entries in for teammates without the lock and leave the warning showing.

### Sandbox mask files left behind at write-deny paths

This warning in `claude doctor` and `/status` lists mask files: 0-byte read-only placeholder files at paths the [sandbox](/docs/en/sandboxing) denies writes to. It appears on Linux and WSL2 when sandboxing is enabled with filesystem isolation on.

In `claude doctor`, the warning reads:

```text theme={null}
- Sandbox mask files left behind at write-deny paths: /home/you/project/.claude/settings.local.json
  Fix: A session leaves one where it was killed, or where it exited while a sandboxed command was still running. Remove each with `rm <path>` while no other Claude Code session is running in that project — a 0-byte read-only file where a settings file belongs makes "Yes, and don't ask again" fail to save, and the sandbox binds it read-only again on every start
```

**What to do:**

* Quit every Claude Code session that can write where the listed files are. Check sessions in the project that holds them, in a worktree of that project, or with that project added as a [working directory](/docs/en/permissions#working-directories). Include [background sessions](/docs/en/agent-view#manage-sessions-from-the-shell) and any session where `/status` showed the warning
* Wait for any command they left running to finish. A placeholder that a sandbox is still using is a live part of its write protection
* In your shell, delete each listed file with `rm`, and confirm if `rm` asks about a write-protected file. The warning names up to three files and counts the rest, so after deleting, run `claude doctor` again in the folder where you saw the warning to list the next ones

Before v2.1.309, the warning read `Stale sandbox mask files left by a killed session`.

Before v2.1.257, `claude doctor` didn't flag these files; earlier versions leave the same placeholders behind when a session is killed.

### Two Claude Code config files exist

Claude Code is using the first file this message names, so what's in the second file isn't in effect. The first is `.config.json`, an older name for [`.claude.json`](/docs/en/claude-directory#ce-claude-json). The message includes a check for which file holds your setup:

```text wrap theme={null}
Two Claude Code config files exist: this run uses /home/you/.claude/.config.json, not /home/you/.claude.json. The file with the higher count here is usually yours, and this prints nothing else from them: grep -c -E '"(hasCompletedOnboarding|mcpServers)"' "/home/you/.claude/.config.json" "/home/you/.claude.json". To end this: if several hosts share this home, first get every host to version 2.1.319 or later, since an older one can write a moved .config.json back. Then stop your Claude processes on every host, move aside the one you do not want, and start none until no host lists it.
```

On Windows, `The one with hasCompletedOnboarding or mcpServers in it is usually yours.` replaces the sentence with the `grep` command.

**What to do:**

**1. Find the file that holds your setup**

* **On Windows**: open both files and see which one has `hasCompletedOnboarding` or `mcpServers` in it
* **On other platforms**: in your shell, run the `grep` command from the message and see which file has the higher count

**2. Update every host that shares the home directory**

If several hosts share this home directory, first update Claude Code on every host to the version the message names or later.

**3. Stop Claude Code**

Stop your Claude Code processes on every host.

**4. Move the file you don't want**

Move the file you don't want out of its folder. Move it rather than delete it, so you can put it back.

**5. Wait before you start Claude Code again**

Don't start Claude Code on any host until no host still lists the moved file at its old path.

The message stops once one of the two files is gone.

### Make this change again later: \~/.claude.json could not be updated

This notice on stderr means a change to [`~/.claude.json`](/docs/en/claude-directory#ce-claude-json), such as a sign-in or an answer to a trust prompt, wasn't saved to the file:

```text theme={null}
Make this change again later: /home/user/.claude.json could not be updated, so it applies to this session only.
```

**What to do:**

* Make the change again in a later session. For example, run `/login` again or answer the trust prompt again.

## Responses seem lower quality than usual

If Claude's answers seem less capable than you expect but no error is shown, the cause is usually conversation state rather than the model itself. Claude Code doesn't silently change model versions. It can switch to a fallback model in these cases:

* A configured [`--fallback-model`](/docs/en/cli-reference#cli-flags) takes over after an availability error, for that turn only, with a notice in the transcript
* An Amazon Bedrock or Google Cloud's Agent Platform startup check finds your default model unavailable, or your account [loses access to it mid-session](/docs/en/amazon-bedrock#when-a-model-is-disabled-mid-session)
* [Automatic model fallback](/docs/en/model-config#automatic-model-fallback) on Fable models, Opus 5.5, Sonnet 5.5, and Opus 5 moves the session to the flagged category's fallback model, when that category has one. A notice appears in the transcript

The Model selection check below catches the second and third cases; the first appears as a transcript notice rather than a `/model` change. [Model configuration](/docs/en/model-config) explains when each fallback applies.

Check these first:

* **Model selection**: run `/model` to confirm you are on the model you expect. A previous `/model` choice or an `ANTHROPIC_MODEL` environment variable may have you on a smaller model than you intended.
* **Effort level**: run `/effort` to check the current reasoning level and raise it for hard debugging or design work. Defaults vary by model, so check before assuming you are below the maximum. See [Adjust effort level](/docs/en/model-config#adjust-effort-level) for per-model defaults and the `ultrathink` shortcut.
* **Context pressure**: run `/context` to see how full the window is. If it is near capacity, run `/compact` at a natural breakpoint or `/clear` to start fresh. See [Explore the context window](/docs/en/context-window) for how auto-compact affects earlier turns.
* **Stale instructions**: large or outdated `CLAUDE.md` files and MCP tool definitions consume context and can steer responses. The `/doctor` checkup flags oversized memory files and unused extensions, and `/context` shows MCP tool token usage. Before v2.1.205, `/doctor` opened a diagnostics screen that flagged oversized memory files and subagent definitions.

When a response goes wrong, rewinding usually works better than replying with corrections. Press Esc twice or run `/rewind` to step back to before the bad turn, then rephrase the prompt with more specifics. Correcting in-thread keeps the wrong attempt in context, which can anchor later answers to it. See [Checkpointing](/docs/en/checkpointing).

If quality still seems off after checking the above, run `/feedback` and describe what you expected versus what you got. Feedback submitted this way includes the conversation transcript, which is the fastest way for Anthropic to diagnose a real regression. See [Report an error](#report-an-error) if `/feedback` is unavailable in your environment.

If Claude warns about a suspected prompt injection, or refuses a request because of a suspected injection, and the text the warning names is context Claude Code adds to the conversation automatically rather than file or web content, run `claude update` and retry. If the warning repeats after updating, [report it](#report-an-error) rather than pasting the flagged content back into the prompt. Before v2.1.201, Sonnet 5 refused some requests the same way.

## Report an error

For errors from components this page doesn't cover, see the relevant guide:

* MCP server failed to connect or authenticate: [MCP](/docs/en/mcp)
* Hook script failed or blocked a tool: [Debug hooks](/docs/en/hooks#debug-hooks)
* Permission denied or filesystem errors during install: [Troubleshoot installation and login](/docs/en/troubleshoot-install)

If an error is not listed here or the suggested fix does not help:

* Run `/feedback` inside Claude Code to send the transcript and a description to Anthropic. The command also offers to open a prefilled GitHub issue. Sending to Anthropic requires [authentication](/docs/en/authentication). On Amazon Bedrock, Google Cloud's Agent Platform, Microsoft Foundry, and other third-party providers, or when no Anthropic credentials are configured, `/feedback` saves a local archive you can send to your Anthropic account representative instead.
* If `/feedback` answers that it's disabled by your organization's policy, see [that message's entry](#feedback-is-disabled-by-your-organizations-policy)
* Run `claude doctor` from your shell for a read-only diagnostic of your installation, or run the `/doctor` checkup inside Claude Code to find and fix setup problems
* Check [status.claude.com](https://status.claude.com) for active incidents
* Search [existing issues](https://github.com/anthropics/claude-code/issues) on GitHub