# Test and tune code review with /eval-builder
Source: https://code.claude.com/docs/en/eval-builder

Find out which of your past bugs `/code-review` catches, tune `REVIEW.md` from the results, and test Claude Approvals classifiers.

The `/eval-builder` command shows you which of your repository's past bugs [`/code-review`](/docs/en/code-review-local) misses, and helps you write [`REVIEW.md`](/docs/en/code-review-customize#use-review-md-for-review-only-rules) rules so that it catches more of them.

It builds an eval that runs `/code-review` on old pull requests from your Git history, to see if the review would have caught their bugs.

The first time you run `/eval-builder`, Claude takes you through these steps:

1. **Find past bugs**: Claude finds pull requests that introduced a bug you later fixed, and saves them as a test set.
2. **Test the review**: `/code-review` reviews each pull request in the set as it was when you merged it, and you see which bugs it catches.
3. **Fix the gaps**: you add a rule to `REVIEW.md` for the bugs it missed, then run the test again to see if the rule helped.

`/eval-builder` can also [test a custom classifier](#test-a-claude-approvals-classifier) for [Claude Approvals](/docs/en/approvals).

## When to use `/eval-builder`

Use `/eval-builder` when:

* **You want to evaluate `/code-review` on your own code**: see which past bugs it catches, and where it has gaps
* **A bug got through review**: find out why `/code-review` missed it, and close the gap with a `REVIEW.md` rule
* **You're changing your root `REVIEW.md`**: check that the change helps before you merge it

## Requirements for `/eval-builder`

`/eval-builder` is in public beta. To use it, you need:

* A [Claude subscription](/docs/en/feature-availability#features-that-require-a-claude-subscription). API keys aren't supported, so if you've set the [`ANTHROPIC_API_KEY` environment variable](/docs/en/authentication#authentication-precedence) in your shell or settings, remove it before you start Claude Code.
* Claude Code v2.1.346 or later
* Telemetry left on. `DISABLE_TELEMETRY`, `CLAUDE_CODE_DISABLE_NONESSENTIAL_TRAFFIC`, and [a few other settings](/docs/en/env-vars#features-that-need-feature-flag-fetching) turn `/eval-builder` off.
* A full clone of a Git repository whose history includes bug fixes or reverts
* For code review evals, a session [model](/docs/en/model-config#setting-your-model) other than Claude Opus 5, such as Claude Opus 5.5, to run and score the reviews
* For code review evals on native Windows, [Git Bash](/docs/en/setup#install-on-native-windows)

On a Claude subscription, `/eval-builder` isn't available to organizations that have [HIPAA enabled](/docs/en/hipaa-setup).

## Use `/eval-builder` to test `/code-review`

To start an eval, open Claude Code in your terminal at your repository root and run `/eval-builder` at the prompt:

```text theme={null}
/eval-builder
```

Claude then takes you through building a test set, running an eval, growing the set, and tuning `REVIEW.md`. When you run the command again, Claude reuses your saved set.

### Build a test set

A test set is a list of past pull requests to run `/code-review` on. Some introduced a bug that you later fixed, and the others are healthy, with no known bug.

Claude finds the pull requests for you, and you check them:

1. Tell Claude where you record incidents, or have it use Git history alone. It finds up to three pull requests that introduced a bug, plus similar healthy ones.
2. Check that each pull request introduced its bug and that the description is right. Then tell Claude to save the set to the `.claude/code-review/eval/` folder.

To share the test set with your team, commit that folder.

### Run an eval

An eval runs `/code-review` on each pull request in your test set, and checks whether it reports the bugs you already know about. To start one, approve the run when Claude offers it. By default, `/code-review` reviews each pull request three times at `high` effort.

> [!NOTE]
>
> Building the test set and running the eval both count toward your usage. Before each run, Claude shows the number of reviews and the run's cost limit, and your total can be higher than that limit.

### Read eval scores

When an eval finishes, Claude shows how many of the known bugs `/code-review` caught, and how many comments it made on healthy pull requests.

This shortened example is from a first run on a public repository:

```text theme={null}
Recall      3 of 4 findings caught
Noise       4.1 comments per review of a healthy PR, 0.3 of them important
```

These lines show how well `/code-review` did:

* **Recall**: how many of the known bugs `/code-review` caught. Each bug is one finding, and a pull request can have more than one. A bug counts as caught when more than half of its pull request's reviews give it a severity of important.
* **Noise**: how many comments `/code-review` makes, on average, when it reviews a healthy pull request. The count includes [nits and pre-existing bugs that a review can hide](/docs/en/code-review-local#show-nits-and-pre-existing-bugs). Comments that you label as real bugs don't count.

> [!NOTE]
>
> These scores are for the `/code-review` command. The [Code Review](/docs/en/code-review) service, which comments on your pull requests on GitHub, runs its own review, so its results can differ.

Each score combines the results from many pull requests. To see which bugs `/code-review` missed and why, ask Claude. The results are saved next to your test set, so you can ask about earlier runs too.

To label important comments on healthy pull requests as real bugs, ask Claude to list them. If noise drops after a `REVIEW.md` change, ask Claude which comments disappeared. Some may have been real bugs.

### Grow a test set

Before you test a `REVIEW.md` rule, have Claude add more pull requests to your test set. Aim for at least 20 that introduced a bug, and as many healthy ones, so that your scores are steady enough to compare.

After you fix another bug, run `/eval-builder` again and have Claude add the pull request that introduced it.

### Tune `REVIEW.md`

Once your test set has 20 pull requests that introduced a bug, the eval keeps about a third of it as a final check. You see only total scores for that third, so you can tell whether a rule also works on bugs you didn't write it for.

Test each `REVIEW.md` rule before you merge it:

1. To keep your runs comparable, [disable auto-updates](/docs/en/setup#disable-auto-updates), and keep the same model and test set.
2. To see how much scores vary between identical runs, run the eval twice before you change `REVIEW.md`.
3. Add a rule to the `REVIEW.md` at your repository root, or ask Claude to suggest one. Create the file if you don't have one.
4. Run the eval again. Claude shows whether the scores changed by `more than chance`, and recommends whether to keep the rule.
5. To make [`/code-review` follow the rule](/docs/en/code-review-local#what-the-review-reads-and-edits), merge `REVIEW.md` into your default branch. The managed Code Review service [reads the same file](/docs/en/code-review-customize#which-branch-review-md-is-read-from), so its reviews can change too.

## Use `/eval-builder` to test an Approvals classifier

To check a [custom classifier's](/docs/en/approvals-classifiers) answers before you merge it, run `/eval-builder classifier` followed by the classifier's name at the Claude Code prompt in your terminal. Along with the [requirements for `/eval-builder`](#requirements), the classifier's [`outputs`](/docs/en/approvals-classifiers#outputs) key has to use `criteria` or `ordinal` types.

This example tests a classifier named `change_risk`:

```text theme={null}
/eval-builder classifier change_risk
```

Claude helps you pick past pull requests, and you say which answer the classifier should give for each one.

The eval then runs the classifier on them and shows how many answers were right, as in this shortened summary:

```text theme={null}
Right       5 of 6 answers (83%), each by more than half of its case's 3 reviews
Wrong       pr-2092 (high, expected risk = low)
```

To fix a wrong answer, change the classifier's files in your working tree and run the eval again. Classifier evals also [count toward your usage](#run-an-eval).

## Related resources

* [Review locally with `/code-review`](/docs/en/code-review-local): run the review that `/eval-builder` tests
* [Customize Code Review](/docs/en/code-review-customize): write the `REVIEW.md` rules you test
* [Approvals classifiers](/docs/en/approvals-classifiers): write the custom classifier you test