# Extend Claude Code
Source: https://code.claude.com/docs/en/features-overview

Understand when to use CLAUDE.md, Skills, subagents, hooks, MCP, and plugins.

Claude Code combines a model that reasons about your code with [built-in tools](/docs/en/how-claude-code-works#tools) for file operations, search, execution, and web access. The built-in tools cover most coding tasks. This guide covers the extension layer: features you add to customize what Claude knows, connect it to external services, and automate workflows.

> [!NOTE]
>
> For how the core agentic loop works, see [How Claude Code works](/docs/en/how-claude-code-works).

**New to Claude Code?** Start with [CLAUDE.md](/docs/en/memory) for project conventions, then add other extensions [as specific triggers come up](#build-your-setup-over-time).

## Overview

Extensions plug into different parts of the agentic loop:

* **[CLAUDE.md](/docs/en/memory)** adds persistent context Claude sees every session
* **[Output styles](/docs/en/output-styles)** set Claude's role, tone, and response format for every response in a session
* **[Skills](/docs/en/skills)** add reusable knowledge and invocable workflows
* **[Code intelligence](/docs/en/tools-reference#lsp-tool-behavior)** connects Claude to a language server for symbol-level navigation and live type errors
* **[MCP](/docs/en/mcp)** connects Claude to external services and tools
* **[Subagents](/docs/en/sub-agents)** run their own loops in isolated context, returning summaries
* **[Dynamic workflows](/docs/en/workflows)** run many subagents from a script Claude writes, returning one result
* **[Cross-session messaging](/docs/en/cross-session-messaging)** lets Claude pass a message from one of your sessions to another
* **[Hooks](/docs/en/hooks-guide)** run your script, HTTP request, MCP tool call, prompt, or subagent when Claude Code reaches a lifecycle event
* **[Plugins](/docs/en/plugins/overview)** and **[marketplaces](/docs/en/plugins/overview)** package and distribute these features

[Skills](/docs/en/skills) are the most flexible extension. A skill is a markdown file containing knowledge, workflows, or instructions. You can invoke skills with a command like `/deploy`, or Claude can load them automatically when relevant. Skills can run in your current conversation or in an isolated context via subagents.

## Match features to your goal

Features range from always-on context that Claude sees every session, to on-demand capabilities you or Claude can invoke, to background automation that runs on specific events. The table below shows what's available and when each one makes sense.

| Feature | What it does | When to use it | Example |
| - | - | - | - |
| **CLAUDE.md** | Persistent context loaded every conversation | Project conventions, "always do X" rules | "Use pnpm, not npm. Run tests before committing." |
| **[Output style](/docs/en/output-styles)** | Instructions that set Claude's role, tone, and response format for a whole session | A voice, length, or format you want in every response, or Claude working as something other than a software engineer | The built-in Concise style for shorter responses; a custom style that answers every question with a diagram first |
| **Skill** | Instructions, knowledge, and workflows Claude can use | Reusable content, reference docs, repeatable tasks | `/deploy` runs your deployment checklist; API docs skill with endpoint patterns |
| **Subagent** | Isolated execution context that returns summarized results | Context isolation, parallel tasks, specialized workers | Research task that reads many files but returns only key findings |
| **[Dynamic workflow](/docs/en/workflows)** | Script Claude writes that runs many subagents in the background | Work that outgrows a handful of subagents, or findings you want cross-checked | Audit a whole codebase, with a second set of agents verifying each finding |
| **[Cross-session messaging](/docs/en/cross-session-messaging)** | Claude delivers a message from one of your sessions to another | Sessions you run yourself that need each other's findings mid-task | One session warns another that a change it made breaks what the other is building on |
| **[Code intelligence](/docs/en/tools-reference#lsp-tool-behavior)** | Language-server navigation and diagnostics | Typed languages, large codebases where grep is slow or imprecise | Jump to a symbol's definition instead of reading the whole file |
| **MCP** | Connect to external services | External data or actions | Query your database, post to Slack, control a browser |
| **Hook** | Script, HTTP request, MCP tool call, prompt, or subagent triggered by events | Automation that must run on every matching event | Run ESLint after every file edit |
| **[Artifact](/docs/en/artifacts)** | Publish session output as a private, interactive web page | Output you want to see or share visually rather than as terminal text | An incident timeline that updates as Claude investigates |

**[Plugins](/docs/en/plugins/overview)** are the packaging layer. A plugin bundles skills, hooks, subagents, and MCP servers into a single installable unit. Plugin skills are namespaced (like `/my-plugin:review`) so multiple plugins can coexist. Use plugins when you want to reuse the same setup across multiple repositories or distribute to others via a **[marketplace](/docs/en/plugins/overview)**.

### Build your setup over time

Each feature has a recognizable trigger, and most teams add them in roughly this order:

| Trigger | Add |
| :- | :- |
| Claude gets a convention or command wrong twice | Add it to [CLAUDE.md](/docs/en/memory) |
| You keep asking Claude to be shorter, explain more, or answer in the same format | Set an [output style](/docs/en/output-styles) |
| You keep typing the same prompt to start a task | Save it as a user-invocable [skill](/docs/en/skills) |
| You paste the same playbook or multi-step procedure into chat for the third time | Capture it as a [skill](/docs/en/skills) |
| You keep copying data from a browser tab Claude can't see | Connect that system as an [MCP server](/docs/en/mcp) |
| Claude reads many files to find where a symbol is defined or used | Install a [code intelligence plugin](/docs/en/plugins/code-intelligence) for your language |
| A side task floods your conversation with output you won't reference again | Route it through a [subagent](/docs/en/sub-agents) |
| You want something to happen every time without asking | Write a [hook](/docs/en/hooks-guide) |
| A second repository needs the same setup | Package it as a [plugin](/docs/en/plugins/overview) |

The same triggers tell you when to update what you already have. A repeated mistake or a recurring review comment is a CLAUDE.md edit, not a one-off correction in chat. A workflow you keep tweaking by hand is a skill that needs another revision.

### Compare similar features

Some features can seem similar. For a deeper walkthrough of choosing between them, see [Steering Claude Code: when to use CLAUDE.md, skills, hooks, and subagents](https://claude.com/blog/steering-claude-code-skills-hooks-rules-subagents-and-more) on the blog. Here's how to tell them apart.

> [tab] Skill vs Subagent
>
> Skills and subagents solve different problems:
>
> * **Skills** are reusable content you can load into any context
> * **Subagents** are isolated workers that run separately from your main conversation
>
> | Aspect | Skill | Subagent |
> | - | - | - |
> | **What it is** | Reusable instructions, knowledge, or workflows | Isolated worker with its own context |
> | **Key benefit** | Share content across contexts | Context isolation. Work happens separately, only summary returns |
> | **[Context window](/docs/en/context-window) impact** | Adds to your main window | Uses a separate window with its own input and output tokens |
> | **Best for** | Reference material, invocable workflows | Tasks that read many files, parallel work, specialized workers |
>
> **Skills can be reference or action.** Reference skills provide knowledge Claude uses throughout your session (like your API style guide). Action skills tell Claude to do something specific (like `/deploy` that runs your deployment workflow).
>
> **Use a subagent** when you need context isolation or when your context window is getting full. The subagent might read dozens of files or run extensive searches, but your main conversation only receives a summary. Since subagent work doesn't consume your main context, this is also useful when you don't need the intermediate work to remain visible. Custom subagents can have their own instructions and can preload skills.
>
> **They can combine.** A subagent can preload specific skills (`skills:` field). A skill can run in isolated context using `context: fork`. See [Skills](/docs/en/skills) for details.

> [tab] CLAUDE.md vs Skill
>
> Both store instructions, but they load differently and serve different purposes.
>
> | Aspect | CLAUDE.md | Skill |
> | - | - | - |
> | **Loads** | Every session, automatically | On demand |
> | **Can trigger workflows** | No | Yes, with `/<name>` |
> | **Best for** | "Always do X" rules | Reference material, invocable workflows |
>
> **Put it in CLAUDE.md** if Claude should always know it: coding conventions, build commands, project structure, "never do X" rules.
>
> **Put it in a skill** if it's reference material Claude needs sometimes (API docs, style guides) or a workflow you trigger with `/<name>` (deploy, review, release).
>
> **Rule of thumb:** Keep CLAUDE.md under 200 lines. If it's growing, move reference content to skills or split into [`.claude/rules/`](/docs/en/memory#organize-rules-with-claude/rules/) files.

> [tab] CLAUDE.md vs Output style
>
> Both give Claude standing instructions. CLAUDE.md carries what Claude should know, and an output style sets how Claude responds.
>
> | Aspect | CLAUDE.md | Output style |
> | - | - | - |
> | **Holds** | Facts and rules about your project | A role, tone, and response format |
> | **Switching** | Always loaded | One active at a time; [switch styles](/docs/en/output-styles#change-your-output-style) whenever you want |
> | **Best for** | Build commands, conventions, "never do X" rules | Shorter responses, explanations alongside code, a non-engineering role |
>
> **Put it in CLAUDE.md** if it's true of the project whatever style you're in: coding conventions, build commands, project structure.
>
> **Use an output style** if it's about the response itself and you might want it off again: length, format, how much Claude explains, or a different role such as a writing assistant. Claude Code includes [built-in styles](/docs/en/output-styles#built-in-output-styles), and you can write your own.
>
> **They combine.** Claude follows both as instructions, so neither is enforced. For anything that has to happen every time, use a [hook](/docs/en/hooks-guide).

> [tab] CLAUDE.md vs Rules vs Skills
>
> All three store instructions, but they load differently:
>
> | Aspect | CLAUDE.md | `.claude/rules/` | Skill |
> | - | - | - | - |
> | **Loads** | Every session | Every session, or when matching files are opened | On demand, when invoked or relevant |
> | **Scope** | Whole project | Can be scoped to file paths | Task-specific |
> | **Best for** | Core conventions and build commands | Language-specific or directory-specific guidelines | Reference material, repeatable workflows |
>
> **Use CLAUDE.md** for instructions every session needs: build commands, test conventions, project architecture.
>
> **Use rules** to keep CLAUDE.md focused. Rules with [`paths` frontmatter](/docs/en/memory#path-specific-rules) only load when Claude works with matching files, saving context.
>
> **Use skills** for content Claude only needs sometimes, like API documentation or a deployment checklist you trigger with `/<name>`.

> [tab] Subagent vs Dynamic workflow
>
> Both do work outside your main conversation. With subagents, Claude decides turn by turn what runs next. In a workflow, the script decides:
>
> * **Subagents** are workers Claude spawns, each returning a summary to the conversation that spawned it
> * **[Dynamic workflows](/docs/en/workflows)** are scripts Claude writes that run many subagents in the background and return one result
>
> **Use a subagent** when you need a quick, focused worker: research a question, verify a claim, review a file. The subagent does the work and returns a summary, so your main conversation stays clean. Subagents that Claude [named](/docs/en/sub-agents#subagent-names) when it spawned them can also [message each other](/docs/en/sub-agents#what-loads-at-startup).
>
> **Use a dynamic workflow** when a job [outgrows a handful of subagents](/docs/en/workflows#when-to-use-a-workflow), or when you want the findings cross-checked before you see them, such as a codebase-wide audit, a large migration, or a plan drafted from several angles. To start one, [ask for a workflow in your prompt](/docs/en/workflows#ask-for-a-workflow-in-your-prompt).
>
> **To pass a finding from one of your sessions to another**, ask the first session's Claude to send it. Claude delivers it with [cross-session messaging](/docs/en/cross-session-messaging). [Run agents in parallel](/docs/en/agents) compares the other ways to run more than one Claude at once, including sessions you hand off and check back on later.

> [tab] MCP vs Skill
>
> MCP connects Claude to external services. Skills extend what Claude knows, including how to use those services effectively.
>
> | Aspect | MCP | Skill |
> | - | - | - |
> | **What it is** | Protocol for connecting to external services | Knowledge, workflows, and reference material |
> | **Provides** | Tools and data access | Knowledge, workflows, reference material |
> | **Examples** | Slack integration, database queries, browser control | Code review checklist, deploy workflow, API style guide |
>
> These solve different problems and work well together:
>
> **MCP** gives Claude purpose-built tools for an external system, with the connection and authentication handled by the server.
>
> **Skills** give Claude knowledge about how to use those tools effectively, plus workflows you can trigger with `/<name>`. A skill might include your team's database schema and query patterns, or a `/post-to-slack` workflow with your team's message formatting rules.

> [tab] Hook vs Skill
>
> Claude Code runs a hook at a lifecycle event; it loads a skill into context for Claude to apply.
>
> | Aspect | Hook | Skill |
> | - | - | - |
> | **Runs** | A shell command, HTTP request, MCP tool call, LLM prompt, or subagent | Instructions Claude reads and follows |
> | **Triggered by** | [Lifecycle events](/docs/en/hooks#hook-events) such as `PostToolUse` or `SessionStart` | You typing `/<name>`, or Claude matching the description to your task |
> | **Determinism** | Fires on its event without Claude deciding | Claude interprets the instructions; outcome can vary |
> | **Context cost** | Zero unless the hook returns output | Description loads each session; full content loads when used |
> | **Best for** | Linting after edits, blocking unsafe commands, logging, notifications | Workflows that need reasoning, reference material, multi-step tasks |
>
> **Use a hook** when the action must happen the same way every time and doesn't need Claude to think. For example: format on save, reject `rm -rf /`, post a Slack message when a session ends.
>
> **Use a skill** when Claude should decide how to apply the steps, or when the content is knowledge rather than a script. For example: a `/release` checklist, your API style guide, a debugging playbook.
>
> **Put guardrails in hooks.** An instruction like "never edit `.env`" in CLAUDE.md or a skill is a request, not a guarantee. A `PreToolUse` hook that blocks the edit is enforcement. If a rule must hold every time, make it a hook rather than a prompt instruction.
>
> **Pair a hook with a skill.** Use a `PostToolUse` hook to run your linter and [send the errors to Claude](/docs/en/hooks#exit-code-2-behavior-per-event). To give Claude your own rules for fixing the errors, write a skill such as `/fix-lint`.

### Precedence among personal, project, and organization features

Personal features apply only to you, project features are shared with your team through the repository, and organization features come from your administrators. If you have the same feature in two places, such as a personal and a project `deploy` skill, what Claude Code uses depends on the feature:

* **CLAUDE.md files and hooks:** all of them apply. When [CLAUDE.md](/docs/en/memory#how-claude-md-files-load) instructions conflict, Claude may follow either one, so keep them consistent. See [hook locations](/docs/en/hooks#hook-locations) for settings that disable some hooks.
* **Skills, subagents, and MCP servers with the same name:** only one applies. If your organization deploys one through [managed settings](/docs/en/managed-settings#delivery-mechanisms), Claude Code uses that one over any that you saved for yourself or in the project. Otherwise, it uses the one that ranks first:
  * [Skills](/docs/en/skills#resolve-skills-that-share-a-name): your personal skill over the project's. A [plugin skill](/docs/en/plugins/components#skills) is prefixed with the plugin's name, so you can use both it and your own.
  * [Subagents](/docs/en/sub-agents#choose-the-subagent-scope): the project's over your personal one.
  * [MCP servers](/docs/en/mcp#scope-hierarchy-and-precedence): the server you added for yourself in this project, then the project's shared one, then the one you added for all your projects.

### Combine features

Each extension solves a different problem: CLAUDE.md handles always-on context, skills handle on-demand knowledge and workflows, MCP handles external connections, subagents handle isolation, and hooks handle automation. Real setups combine them based on your workflow.

For example, you might use CLAUDE.md for project conventions, a skill for your deployment workflow, MCP to connect to your database, and a hook to run linting after every edit. Each feature handles what it's best at.

| Pattern | How it works | Example |
| - | - | - |
| **Skill + MCP** | MCP provides the connection; a skill teaches Claude how to use it well | MCP connects to your database, a skill documents your schema and query patterns |
| **Skill + Subagent** | A skill spawns subagents for parallel work | `/audit` skill kicks off security, performance, and style subagents that work in isolated context |
| **CLAUDE.md + Skills** | CLAUDE.md holds always-on rules; skills hold reference material loaded on demand | CLAUDE.md says "follow our API conventions," a skill contains the full API style guide |
| **Hook + MCP** | A hook triggers external actions through MCP | Post-edit hook sends a Slack notification when Claude modifies critical files |

## Understand context costs

Every feature you add consumes some of Claude's context. Too much can fill up your context window, but it can also add noise that makes Claude less effective; skills may not trigger correctly, or Claude may lose track of your conventions. Understanding these trade-offs helps you build an effective setup. For an interactive view of how these features combine in a running session, see [Explore the context window](/docs/en/context-window).

### Context cost by feature

Each feature has a different loading strategy and context cost:

| Feature | When it loads | What loads | Context cost |
| - | - | - | - |
| **CLAUDE.md** | Session start | Content of each file that loads at session start | Every request |
| **Output styles** | Session start, and again when you switch styles | The active style's full instructions; nothing for the Default style | Every request |
| **Skills** | Session start + when used | Descriptions at start, full content when used | Low (descriptions every request)\* |
| **MCP servers** | Session start | Tool names; full schemas on demand | Low until a tool is used |
| **Code intelligence** | After file edits and on demand | Diagnostics after edits; symbol locations on lookup | Low; reduces file reads elsewhere |
| **Subagents** | When spawned | Fresh context with specified skills, or the parent conversation for a [fork](/docs/en/sub-agents#fork-the-current-conversation) | Isolated from main session |
| **Hooks** | On trigger | Nothing (runs externally) | Zero, unless hook returns additional context |

\*Set [`disable-model-invocation: true`](/docs/en/skills#control-who-invokes-a-skill) in a skill's frontmatter to keep its description out of Claude's context. For a skill you didn't write, set [`skillOverrides`](/docs/en/skills#override-skill-visibility-from-settings) in settings to do the same without editing its file.

### Understand how features load

Each feature loads at different points in your session. The tabs below explain when each one loads and what goes into context.

![Context loading: CLAUDE.md loads at session start and stays in every request. MCP tool names load at start with full schemas deferred until use. Skills load descriptions at start, full content on invocation. Subagents get isolated context. Hooks run externally.](https://mintcdn.com/claude-code/gL7ZNMqlDOLl_1GR/images/context-loading.svg?fit=max\&auto=format\&n=gL7ZNMqlDOLl_1GR\&q=85\&s=58de81c4e5e3037d22826e38819f4244)

> [tab] CLAUDE.md
>
> **When:** Session start
>
> **What loads:** Content of each CLAUDE.md file that loads at session start (managed, user, and project levels).
>
> **Inheritance:** Claude reads CLAUDE.md files from your working directory and the directories above it. It discovers nested ones under your working directory as it works with files there. See [How CLAUDE.md files load](/docs/en/memory#how-claude-md-files-load) for details. If a nested CLAUDE.md is over its [per-file size limit](/docs/en/memory#claude-ignores-the-end-of-my-subdirectory-claude-md), Claude receives only the start of the file.
>
> > [!TIP]
> >
> > Keep CLAUDE.md under 200 lines. Move reference material to skills, which load on demand. To get [trim proposals for a checked-in CLAUDE.md](/docs/en/memory#my-claude-md-is-too-large), run `/doctor`.

> [tab] Skills
>
> Skills are extra capabilities in Claude's toolkit. They can be reference material (like an API style guide) or invocable workflows you trigger with `/<name>` (like `/deploy`). Claude Code includes [bundled skills](/docs/en/commands) like `/code-review`, `/batch`, and `/debug`. You can also create your own.
>
> **When:** Depends on the skill's configuration. By default, descriptions load at session start and full content loads when used. For user-only skills (`disable-model-invocation: true`), nothing loads until you invoke them.
>
> **What loads:** For model-invocable skills, Claude sees names and descriptions in every request. When you invoke a skill with `/<name>` or Claude loads it automatically, the full content loads into your conversation.
>
> **How Claude chooses skills:** Claude matches your task against skill descriptions to decide which are relevant. If descriptions are vague or overlap, Claude may load the wrong skill or miss one that would help. To tell Claude to use a specific skill, invoke it with `/<name>`.
>
> **Context cost:** Low until used. User-only skills have zero cost until invoked.
>
> **In subagents:** The full content of skills listed in a subagent's `skills` field [loads into its context at launch](/docs/en/sub-agents#preload-skills-into-subagents), rather than on demand. Subagents can still discover and invoke unlisted project, user, and plugin skills through the Skill tool.
>
> > [!TIP]
> >
> > Use `disable-model-invocation: true` for skills with side effects. This saves context and ensures they run only when you name them.

> [tab] MCP servers
>
> **When:** Session start.
>
> **What loads:** Tool names and server instructions from connected servers. Full JSON schemas stay deferred until Claude needs a specific tool.
>
> **Context cost:** [Tool search](/docs/en/mcp#scale-with-mcp-tool-search) is on by default, so idle MCP tools consume minimal context.
>
> > [!TIP]
> >
> > Run `/mcp` to see each server's connection status. Run `/context all` to see how many tokens each loaded MCP tool uses. Claude Code [reconnects to remote servers automatically](/docs/en/mcp#automatic-reconnection) if they drop, and you can disconnect servers you're not actively using.

> [tab] Code intelligence
>
> **When:** After file edits, and on demand when Claude navigates code.
>
> **What loads:** Type errors and warnings after each file edit. Definition, reference, and type information when Claude looks up a symbol.
>
> **Context cost:** Low. Symbol lookups often replace broad file reads, so net context use can go down.
>
> > [!TIP]
> >
> > The LSP tool is inactive until you install a [code intelligence plugin](/docs/en/plugins/code-intelligence) for your language.

> [tab] Subagents
>
> **When:** On demand, when you or Claude spawns one for a task.
>
> **What loads:** Fresh, isolated context that includes:
>
> * The agent's own system prompt
> * Full content of skills listed in the agent's `skills:` field
> * CLAUDE.md and git status. The built-in Explore and Plan agents [start with neither](/docs/en/sub-agents#what-loads-at-startup), and an agent whose definition sets [`omitClaudeMd`](/docs/en/sub-agents#supported-frontmatter-fields) starts without the user, project, and local CLAUDE.md files.
> * Whatever context the lead agent passes in the prompt
>
> For a [fork](/docs/en/sub-agents#fork-the-current-conversation), Claude Code loads the parent's conversation so far, system prompt, and tools instead.
>
> **Context cost:** Isolated from main session.
>
> > [!TIP]
> >
> > Use subagents for work that doesn't need your full conversation context. Their isolation prevents bloating your main session.

> [tab] Hooks
>
> **When:** On trigger. Claude Code runs hooks at specific lifecycle events like tool execution, session boundaries, prompt submission, permission requests, and compaction. See [Hooks](/docs/en/hooks) for the full list.
>
> **What loads:** Nothing by default. Hooks execute outside the main conversation.
>
> **Context cost:** Zero, unless the hook returns output that gets added as messages to your conversation.
>
> > [!TIP]
> >
> > Hooks are ideal for side effects (linting, logging) that don't need to affect Claude's context.

## Learn more

Each feature has its own guide with setup instructions, examples, and configuration options.

> [card] [CLAUDE.md](/docs/en/memory)
>
> Store project context, conventions, and instructions

> [card] [Skills](/docs/en/skills)
>
> Give Claude domain expertise and reusable workflows

> [card] [Subagents](/docs/en/sub-agents)
>
> Offload work to isolated context

> [card] [Dynamic workflows](/docs/en/workflows)
>
> Run many subagents from one script

> [card] [Cross-session messaging](/docs/en/cross-session-messaging)
>
> Let Claude message your other sessions

> [card] [MCP](/docs/en/mcp)
>
> Connect Claude to external services

> [card] [Hooks](/docs/en/hooks-guide)
>
> Automate actions with hooks

> [card] [Plugins](/docs/en/plugins/overview)
>
> Bundle and share feature sets

> [card] [Marketplaces](/docs/en/plugins/create-marketplace)
>
> Host and distribute plugin collections