# Claude Code GitHub Actions
Source: https://code.claude.com/docs/en/github-actions

Run Claude Code in GitHub Actions workflows to respond to @claude mentions, automate tasks, and turn issues into pull requests

[Claude Code GitHub Actions](https://github.com/anthropics/claude-code-action) is a GitHub Action that runs Claude Code inside your repository's workflows. Mention `@claude` in a pull request or issue comment to have Claude analyze code, implement changes, and push commits. You can also give the Claude Code GitHub Action a prompt to run automatically on any GitHub event. Use it to turn issues into pull requests, fix bugs from a comment, or automate recurring tasks.

Several products share the Claude Code name. This page covers the `claude-code-action` workflow integration, which you configure with workflow files in your repository. For the related products, see:

* [Code Review](/docs/en/code-review): automatic review on every pull request, without writing a workflow
* [Claude Code in the cloud](/docs/en/claude-code-on-the-web): Claude Code sessions that run on cloud infrastructure instead of your machine
* [Claude Agent SDK](/docs/en/agent-sdk/overview): custom automation outside GitHub Actions. The Claude Code GitHub Action is built on the SDK
* [GitHub Enterprise Server](/docs/en/github-enterprise-server): Claude Code with self-hosted GitHub

## Setup

You can set up the Claude Code GitHub Action in one of two ways:

* **Quick setup**: run `/install-github-app` from Claude Code, which sets up the authentication secret and workflow files for you
* **Manual setup**: install the app, add the secret, and copy the workflow file into your repository yourself. Use this path when you don't run Claude Code locally, when the command fails, or when you want full control of the workflow files

For either path, you need admin access to the repository.

### Quick setup

`/install-github-app` works only with github.com repositories. If your repository's git remote is on gitlab.com or bitbucket.org, the command prints a notice and exits instead of starting setup. To run Claude Code from GitLab pipelines, see [Claude Code GitLab CI/CD](/docs/en/gitlab-ci-cd).

During quick setup, you install the Claude GitHub App in your browser, then create and merge a pull request.

**1. Sign in to the GitHub CLI**

Install the [GitHub CLI](https://cli.github.com). If you aren't signed in yet, run `gh auth login` in your shell.

**2. Start setup from Claude Code**

In your shell, run `claude` in the repository you want to connect. At the Claude Code prompt, run `/install-github-app`.

If setup reports missing GitHub CLI permissions, run the command it prints and start again.

**3. Install the Claude GitHub App**

When the [Claude GitHub App](https://github.com/apps/claude) page opens in your browser, install the app and give it access to your repository. Then return to Claude Code and press Enter.

**4. Select the workflows**

Select **Set up GitHub Actions workflows**. To stop with only the app installed, decline the workflow setup and run `/install-github-app` again later.

In the workflow list, deselect the `@claude` mentions workflow or the pull request review workflow if you don't want both.

If the repository already has a `claude.yml` workflow file, an update prompt replaces the workflow list. To keep your file, select **Skip workflow update (configure secrets only)**, then skip the pull request step.

**5. Choose a credential for the workflows**

When asked, choose between creating a long-lived token with your Claude subscription and pasting in an API key. If Claude Code already has an API key, you skip this question and use that key.

By default, Claude Code saves the credential as a repository secret, named `ANTHROPIC_API_KEY` for an API key or `CLAUDE_CODE_OAUTH_TOKEN` for a subscription token.

**6. Confirm the changes**

When Claude Code lists the planned changes to your repository, select **Yes, make these changes**.

**7. Create and merge the pull request**

Claude Code pushes a branch with the workflow files, already set to use your secret, and opens GitHub with a pull request ready for you to create. Create and merge that pull request to turn on the workflows. To test mentions, tag `@claude` in an issue comment.

To stop setup partway through, press Esc in Claude Code. Claude Code finishes any change it's already writing to the repository and doesn't start new ones. The closing message lists what already happened in the repository, such as a pushed branch or a saved secret.

If you select the review workflow, Claude posts each review on the pull request. Claude [skips some pull requests](#run-a-skill), such as drafts.

To update a review workflow file made before v2.1.229, add:

* `--comment` to the `prompt` line, as in the [review example](#run-a-skill)
* The example's `claude_args` line

> [!NOTE]
>
> * When you install the GitHub App, you grant it several permissions. See [GitHub App permissions](#github-app-permissions) for the full set
> * Quick setup works with the Claude API and Claude subscriptions. If you use Amazon Bedrock, Google Cloud's Agent Platform, or Microsoft Foundry, see [Use Claude Code GitHub Actions with cloud providers](/docs/en/github-actions-cloud-providers)

### Manual setup

To configure the Claude Code GitHub Action without running `/install-github-app`, install the app, add a secret, and copy a workflow file yourself:

**1. Install the Claude GitHub App**

Install the [Claude GitHub App](https://github.com/apps/claude) to your repository. The Claude Code GitHub Action relies on three of the app's permissions:

* **Contents**: read and write, so Claude can modify repository files
* **Issues**: read and write, so Claude can respond to issues
* **Pull requests**: read and write, so Claude can create PRs and push changes

During installation, you also grant permissions that other Claude features use. See [GitHub App permissions](#github-app-permissions) for the full set.

**2. Add an authentication secret**

Add one of the following secrets to your repository, depending on how you authenticate. See GitHub's guide to [using secrets in GitHub Actions](https://docs.github.com/en/actions/security-guides/using-secrets-in-github-actions).

* `ANTHROPIC_API_KEY`: a Claude API key from the [Claude Console](https://platform.claude.com)
* `CLAUDE_CODE_OAUTH_TOKEN`: an OAuth token that authenticates with your Claude subscription, available on Pro, Max, Ultra, Team, and Enterprise plans. Generate one by running `claude setup-token` locally. See [Generate a long-lived token](/docs/en/authentication#generate-a-long-lived-token)

In workflow files, pass the secret to the matching input: `anthropic_api_key` for an API key, or `claude_code_oauth_token` for an OAuth token.

**3. Copy the workflow file**

Copy [examples/claude.yml](https://github.com/anthropics/claude-code-action/blob/main/examples/claude.yml) into your repository's `.github/workflows/` directory. The file is a working workflow, not just an example. As committed, Claude responds whenever someone mentions `@claude` in an issue or pull request, authenticating with the `ANTHROPIC_API_KEY` secret. If you added `CLAUDE_CODE_OAUTH_TOKEN` instead, change the workflow's `anthropic_api_key` line to `claude_code_oauth_token: ${{ secrets.CLAUDE_CODE_OAUTH_TOKEN }}`.

> [!TIP]
>
> After setup, test the Claude Code GitHub Action by tagging `@claude` in an issue or PR comment.

### Set up for an organization

With quick setup or manual setup, you configure one repository at a time. To roll the Claude Code GitHub Action out across an organization, do the following:

* Install the [Claude GitHub App](https://github.com/apps/claude) once at the organization level, choosing all repositories or a selected list
* Store the authentication secret as an organization-level Actions secret so each repository doesn't need its own copy
* Add the workflow file to each repository that should run the Claude Code GitHub Action, or define the job once as a [reusable workflow](https://docs.github.com/en/actions/using-workflows/reusing-workflows) that each repository calls

For a secret shared across repositories, use a Claude Console API key that keeps working after its creator leaves, such as a [service account key](https://platform.claude.com/docs/en/manage-claude/api-keys#key-types) scoped to one [Console workspace](https://platform.claude.com/docs/en/manage-claude/workspaces). Avoid an OAuth token, which is tied to the subscription of the person who ran `claude setup-token`.

To avoid storing a long-lived secret entirely, authenticate through workload identity federation, where the Claude Code GitHub Action exchanges the workflow's GitHub OpenID Connect (OIDC) token for Claude API access through a Claude Console service account. Set these inputs:

* `anthropic_federation_rule_id`: the federation rule ID, `fdrl_...`
* `anthropic_organization_id`: your Anthropic organization ID
* `anthropic_service_account_id`: the service account ID, `svac_...`. Optional, since the federation rule you create in the Console already targets a service account
* `anthropic_workspace_id`: the workspace ID, `wrkspc_...`. Optional when the federation rule targets a single workspace

Grant the workflow the `id-token: write` permission, which the Claude Code GitHub Action needs for the federation exchange even when you pass your own `github_token`. See the [Claude Code GitHub Action's setup guide](https://github.com/anthropics/claude-code-action/blob/main/docs/setup.md) for the Console-side configuration.

For data handling and retention questions in a security review, see [data usage](/docs/en/data-usage) and [security](/docs/en/security).

### Uninstall

To remove the Claude Code GitHub Action, undo each piece of the setup that applies to your installation:

* **Workflow files**: delete the workflows that use `anthropics/claude-code-action` from `.github/workflows/`. If you used quick setup, look for `claude.yml` and, if you selected the review workflow, `claude-code-review.yml`. With the workflows deleted, the Claude Code GitHub Action no longer runs
* **Secrets**: delete the `ANTHROPIC_API_KEY` or `CLAUDE_CODE_OAUTH_TOKEN` secret from the repository, and from organization-level Actions secrets if you [shared it across repositories](#set-up-for-an-organization). If you delete a secret, the credential it held stays valid. To retire an API key entirely, also delete the key in the [Claude Console](https://platform.claude.com)
* **GitHub App**: uninstall the Claude GitHub App in your repository or organization settings under GitHub Apps, but only if you don't use it for another Claude feature, such as Code Review or web auto-fix

If you configured a [cloud provider](/docs/en/github-actions-cloud-providers), also delete the provider secrets, such as `AWS_ROLE_TO_ASSUME`, the `GCP_*` secrets, or the `AZURE_*` secrets, and uninstall the custom GitHub App along with its `APP_ID` and `APP_PRIVATE_KEY` secrets.

### GitHub App permissions

The [Claude GitHub App](https://github.com/apps/claude) is shared by every Claude feature that integrates with GitHub, including the Claude Code GitHub Action, [Code Review](/docs/en/code-review), and [auto-fix for pull requests](/docs/en/claude-code-on-the-web#auto-fix-pull-requests) in cloud sessions. A GitHub App has a single permission set covering all of its features, so the set includes some permissions that the Claude Code GitHub Action doesn't use.

When you install the app, you grant the following permissions:

| Permission | Access |
| - | - |
| Actions | Read and write |
| Administration | Read |
| Checks | Read and write |
| Contents | Read and write |
| Dependabot alerts | Read |
| Discussions | Read and write |
| Issues | Read and write |
| Members | Read |
| Merge queues | Read |
| Metadata | Read |
| Pull requests | Read and write |
| Repository creation | Read and write |
| Repository hooks | Read and write |
| Statuses | Read |
| Workflows | Read and write |

The permission set can also change ahead of the features that use it. When the app requests a permission it didn't have before, GitHub prompts the account owner to approve it, an organization owner for an organization install, and the installation keeps its old permissions until they do. For example, when Actions access changes from read to write, the app can re-run workflows rather than only view runs and logs, so GitHub asks the owner to approve the change.

When you install the app, you accept its full permission set. GitHub doesn't let you accept a subset. If your organization requires only the permissions the Claude Code GitHub Action uses, create a custom GitHub App with Contents, Issues, and Pull requests instead, following the [Claude Code GitHub Action's setup guide](https://github.com/anthropics/claude-code-action/blob/main/docs/setup.md). A custom app covers only the Claude Code GitHub Action. Code Review and web auto-fix still require the official app.

For details on how the Claude Code GitHub Action limits what Claude can do with these permissions, see the [security documentation](https://github.com/anthropics/claude-code-action/blob/main/docs/security.md).

## Interactive and automation modes

The Claude Code GitHub Action detects how to run from your workflow configuration:

* **Interactive mode**: when the workflow provides no `prompt` input, Claude waits for the trigger phrase, `@claude` by default, in an issue or pull request comment, in a pull request review, or in the body or title of a newly opened issue, then responds to that request. Progress and results appear as a comment on the triggering issue or PR.
* **Automation mode**: when the workflow provides a `prompt` input, Claude runs without waiting for a mention, subject to the [checks on who can trigger runs](#who-can-trigger-runs). Claude can post to the issue or pull request when the prompt directs it to and it has a tool that can post, as in the [code-review example](#run-a-skill).

### Who can trigger runs

In both modes, the Claude Code GitHub Action runs two checks on the triggering actor before Claude starts, and the run fails when either check rejects it:

* **Write access**: on issue and pull request events, the triggering user must have write access to the repository. To allow specific users without write access, set `allowed_non_write_users` and pass your own `github_token` input. Events that no user authors, such as a `schedule` trigger, skip this check.
* **Human actor**: on every event, the Claude Code GitHub Action rejects a bot actor unless you list it in `allowed_bots`, which keeps bots from triggering Claude in a loop. This check also applies to scheduled runs, which GitHub attributes to a repository user, usually the one who last changed the workflow's `cron` schedule. If that user is a bot, list it in `allowed_bots`.

## Example use cases

The [examples directory](https://github.com/anthropics/claude-code-action/tree/main/examples) contains ready-to-use workflows for different scenarios.

The examples on this page show API key authentication. If you authenticate with a Claude subscription, replace the `anthropic_api_key` line in any example with `claude_code_oauth_token: ${{ secrets.CLAUDE_CODE_OAUTH_TOKEN }}`.

### Respond to @claude mentions

This workflow runs the Claude Code GitHub Action in interactive mode, so Claude responds whenever someone mentions `@claude` in an issue or PR comment.

```yaml theme={null}
name: Claude Code
on:
  issue_comment:
    types: [created]
  pull_request_review_comment:
    types: [created]
jobs:
  claude:
    if: contains(github.event.comment.body, '@claude')
    runs-on: ubuntu-latest
    permissions:
      contents: write
      pull-requests: write
      issues: write
      id-token: write
      actions: read
    steps:
      - uses: actions/checkout@v6
        with:
          fetch-depth: 1
      - uses: anthropics/claude-code-action@v1
        with:
          anthropic_api_key: ${{ secrets.ANTHROPIC_API_KEY }}
```

The parts of this workflow that aren't boilerplate:

* `id-token: write`: required for the Claude Code GitHub Action's default GitHub App authentication
* `actions: read`: lets Claude read CI results on PRs
* `actions/checkout`: gives Claude a local copy of the repository to work in
* `if`: keeps runners from starting on comments that don't mention `@claude`. The Claude Code GitHub Action also checks the trigger phrase itself before responding

Once the workflow is in place, mention `@claude` in any issue or PR comment with a request:

```text wrap theme={null}
@claude implement this feature based on the issue description
@claude how should I implement user authentication for this endpoint?
@claude fix the TypeError in the user dashboard component
```

Claude replies in a comment on the same issue or PR and updates it as it works.

### Run a skill

The `prompt` input accepts a [skill](/docs/en/skills) invocation as well as plain text:

* For a skill in your repository's `.claude/skills/` directory, run `actions/checkout` before the `anthropics/claude-code-action` step so the skill files are available on the runner, then pass `/skill-name` as the `prompt`.
* For a skill packaged in a [plugin](/docs/en/plugins/overview), install the plugin with the `plugin_marketplaces` and `plugins` inputs, then pass the namespaced `/plugin-name:skill-name` as the `prompt`. The `plugins` input takes `plugin-name@marketplace-name`, where the marketplace name comes from the marketplace's own manifest rather than its repository URL.

The following workflow installs the `code-review` plugin and runs its skill when a pull request is opened, updated, reopened, or marked ready for review. It runs the same plugin as the review workflow from quick setup. Use a workflow like this when you want to control the prompt, model, and triggers yourself. For automatic reviews without maintaining a workflow file, see [Code Review](/docs/en/code-review). On public repositories, GitHub withholds secrets from runs triggered by fork pull requests, so the review runs only on pull requests from branches in the same repository.

```yaml theme={null}
name: Code Review
on:
  pull_request:
    types: [opened, synchronize, ready_for_review, reopened]
jobs:
  review:
    runs-on: ubuntu-latest
    permissions:
      contents: read
      pull-requests: read
      issues: read
      id-token: write
    steps:
      - uses: actions/checkout@v6
        with:
          fetch-depth: 1
      - uses: anthropics/claude-code-action@v1
        with:
          anthropic_api_key: ${{ secrets.ANTHROPIC_API_KEY }}
          plugin_marketplaces: "https://github.com/anthropics/claude-plugins-official.git"
          plugins: "code-review@claude-plugins-official"
          prompt: "/code-review:code-review --comment ${{ github.repository }}/pull/${{ github.event.pull_request.number }}"
          claude_args: '--allowedTools "mcp__github_inline_comment__create_inline_comment"'
```

Two lines in this workflow control where the review goes:

* **`--comment`**: keep this flag to get the review on the pull request, as an inline comment on each issue that Claude finds or one summary comment when it finds none.
* **`claude_args`**: keep this line even though the skill's own `allowed-tools` frontmatter names the same tool, because the Claude Code GitHub Action starts the MCP server that posts inline comments only when `--allowedTools` in `claude_args` names it.

Claude skips draft and closed pull requests, pull requests it judges not to need a review, such as automated or trivial ones, and pull requests that already have a comment from Claude.

### Run on a schedule

To run the Claude Code GitHub Action on a cron schedule, add a `schedule` trigger and a `prompt` input. GitHub runs scheduled workflows only from the default branch and disables the schedule in public repositories after 60 days without repository activity.

This workflow generates a report at 09:00 UTC each day. If you trust everyone who writes the commits and issues that Claude reads, add `display_report: "true"` under `with:` to see the report in the run's summary. Anyone who can view the run can read it.

```yaml theme={null}
name: Daily Report
on:
  schedule:
    - cron: "0 9 * * *"
jobs:
  report:
    runs-on: ubuntu-latest
    permissions:
      contents: read
      issues: read
      id-token: write
    steps:
      - uses: anthropics/claude-code-action@v1
        with:
          anthropic_api_key: ${{ secrets.ANTHROPIC_API_KEY }}
          prompt: "Generate a summary of yesterday's commits and open issues in ${{ github.repository }}"
          claude_args: |
            --model claude-opus-5-5
            --allowedTools "mcp__github__list_commits,mcp__github__list_issues"
```

The workflow's `claude_args` line [passes CLI arguments](#pass-cli-arguments) that select the model and allow two GitHub MCP tools. Claude reads commits and issues through the GitHub API with those tools, so you can omit the checkout step.

## Best practices

### Define project standards in CLAUDE.md

Create a `CLAUDE.md` file in your repository root to define code style guidelines, review criteria, project-specific rules, and preferred patterns. Claude follows these guidelines when creating PRs and responding to requests. See the [memory documentation](/docs/en/memory) for details.

### Protect your credentials

> [!WARNING]
>
> Never commit API keys or OAuth tokens directly to your repository. Always store them as GitHub Secrets and reference them in workflows, for example `anthropic_api_key: ${{ secrets.ANTHROPIC_API_KEY }}`.

Grant the workflow only the permissions it needs, and review Claude's changes before merging.

For security guidance including permissions and authentication, see the [Claude Code Action security documentation](https://github.com/anthropics/claude-code-action/blob/main/docs/security.md).

### Manage costs

Each run consumes two kinds of resources:

* **GitHub Actions minutes**: the Claude Code GitHub Action runs on GitHub-hosted runners, which consume your GitHub Actions minutes. See [GitHub's billing documentation](https://docs.github.com/en/billing/managing-billing-for-your-products/managing-billing-for-github-actions/about-billing-for-github-actions) for pricing and minute limits.
* **API tokens**: each interaction consumes tokens based on the length of prompts and responses, task complexity, and codebase size. See [Claude's pricing page](https://claude.com/platform/api) for current token rates. If you authenticate with an OAuth token, runs use your Claude subscription instead of API billing.

You can lower both kinds of cost by giving Claude clearer context and by capping how much work each run can do:

* Write specific `@claude` requests so Claude needs fewer turns to finish
* Use issue templates to provide context up front
* Keep your `CLAUDE.md` concise, since Claude reads it on every run
* Set `--max-turns` in `claude_args` to limit iterations
* Set workflow-level timeouts to avoid runaway jobs
* Use GitHub's concurrency controls to limit parallel runs

For usage tracking across your organization, see the [analytics dashboard](/docs/en/analytics) and [monitoring](/docs/en/monitoring-usage). For how usage is measured and billed, see [costs](/docs/en/costs).

## Use a cloud provider

By default, the Claude Code GitHub Action calls the Claude API directly with your API key or OAuth token. To route inference through your own cloud account instead, set the input for your provider and follow [Use Claude Code GitHub Actions with cloud providers](/docs/en/github-actions-cloud-providers):

* **Amazon Bedrock**: `use_bedrock: "true"`
* **Google Cloud's Agent Platform**: `use_vertex: "true"`
* **Microsoft Foundry**: `use_foundry: "true"`

With all three providers, you authenticate through OIDC identity federation instead of a Claude API key, so you store no static cloud credentials in your repository.

## Troubleshooting

### Claude not responding to @claude commands

* Verify the GitHub App is installed on the repository
* Check that workflows are enabled for the repository
* Ensure your API key or OAuth token is set in repository secrets
* Confirm the comment contains `@claude` as a complete word, not `/claude` or `@claude-bot`
* Confirm the commenting user has write access to the repository. See [Who can trigger runs](#who-can-trigger-runs) for the exceptions

### CI not running on Claude's commits

* GitHub doesn't trigger workflows on commits made with the default `GITHUB_TOKEN`. If you pass `github_token: ${{ secrets.GITHUB_TOKEN }}` to the Claude Code GitHub Action, remove it so it authenticates as the Claude GitHub App, or pass a custom app token instead
* Check that your CI workflow's triggers include the events Claude's pushes produce, such as `push` or `pull_request`

### Authentication errors

* Confirm the API key or OAuth token is valid by testing it locally with `claude` before debugging the workflow
* For Bedrock, Agent Platform, and Foundry, see the cloud provider page's [troubleshooting section](/docs/en/github-actions-cloud-providers#troubleshooting)

For more solutions, see the Claude Code GitHub Action's [FAQ](https://github.com/anthropics/claude-code-action/blob/main/docs/faq.md).

## Advanced configuration

### Action parameters

These are the most commonly used inputs for the Claude Code GitHub Action. Each maps to a `with:` key in the `anthropics/claude-code-action` step.

| Parameter | Description | Required |
| - | - | - |
| `prompt` | Instructions for Claude, as plain text or a [skill](/docs/en/skills) invocation. When omitted, Claude responds to the [trigger phrase](#interactive-and-automation-modes) instead | No |
| `claude_args` | CLI arguments passed to Claude Code | No |
| `anthropic_api_key` | Claude API key | For the Claude API, unless you use `claude_code_oauth_token` or [workload identity federation](#set-up-for-an-organization). Not needed for Bedrock, Agent Platform, or Foundry. For an [LLM gateway](/docs/en/llm-gateway-connect#github-actions), set the credential in the step's `env` block |
| `claude_code_oauth_token` | OAuth token for authenticating with a Claude subscription, generated with `claude setup-token` | No |
| `github_token` | Token for GitHub operations. When omitted, the Claude Code GitHub Action authenticates as the Claude GitHub App | No |
| `plugin_marketplaces` | Newline-separated list of plugin marketplace Git URLs | No |
| `plugins` | Newline-separated list of plugin names to install before execution | No |
| `settings` | Claude Code settings, as a JSON string or a path to a settings JSON file | No |
| `trigger_phrase` | Trigger phrase Claude responds to. Default: `@claude` | No |
| `use_bedrock` | Use Amazon Bedrock instead of the Claude API | No |
| `use_vertex` | Use Google Cloud's Agent Platform instead of the Claude API | No |
| `use_foundry` | Use Microsoft Foundry instead of the Claude API | No |

For the full input list, see the Claude Code GitHub Action's [configuration reference](https://github.com/anthropics/claude-code-action/blob/main/docs/usage.md#inputs).

### Pass CLI arguments

The `claude_args` parameter accepts any [Claude Code CLI argument](/docs/en/cli-reference):

```yaml theme={null}
claude_args: "--max-turns 5 --model claude-sonnet-5 --mcp-config /path/to/config.json"
```

Common arguments:

* `--max-turns`: limit the number of conversation turns
* `--model`: model to use, for example `claude-sonnet-5`. Without this argument, Claude Code uses the [default model](/docs/en/model-config#default-model-setting) for your account type and for the version that the action installs. That version can be older than the latest release
* `--mcp-config`: path to [MCP configuration](/docs/en/mcp)
* `--allowedTools`: comma-separated list of tools to pre-approve. The `--allowed-tools` alias also works
* `--debug`: enable debug output

To pre-approve built-in tools through settings, add a [`permissions.allow` rule](/docs/en/permissions#permission-rule-syntax) to the `settings` input.

## Upgrade from beta

If your workflows still reference `anthropics/claude-code-action@beta`, update them to v1:

1. Change `@beta` to `@v1` in the `uses` line
2. Remove the `mode` input, since the Claude Code GitHub Action now [detects the mode automatically](#interactive-and-automation-modes)
3. Replace `direct_prompt` with `prompt`
4. Move CLI options such as `max_turns` and `model` into `claude_args`. `custom_instructions` has no same-name flag and becomes `--append-system-prompt`

For the full input mapping and before-and-after examples, see the [migration guide](https://github.com/anthropics/claude-code-action/blob/main/docs/migration-guide.md).

## What's next

* [Use Claude Code GitHub Actions with cloud providers](/docs/en/github-actions-cloud-providers): route inference through Amazon Bedrock, Google Cloud's Agent Platform, or Microsoft Foundry
* [Configuration reference](https://github.com/anthropics/claude-code-action/blob/main/docs/usage.md#inputs): the full list of action inputs
* [Examples directory](https://github.com/anthropics/claude-code-action/tree/main/examples): ready-to-use workflows for more scenarios
* [Code Review](/docs/en/code-review): automatic pull request review without maintaining a workflow file