# Use Claude Code GitHub Actions with cloud providers
Source: https://code.claude.com/docs/en/github-actions-cloud-providers

Run Claude Code GitHub Actions through Amazon Bedrock, Google Cloud's Agent Platform, or Microsoft Foundry instead of the Claude API

[Claude Code GitHub Actions](/docs/en/github-actions) calls the Claude API by default. To route inference through your own cloud account instead, set the Claude Code GitHub Action's provider input and configure your cloud to trust the workflow's OpenID Connect (OIDC) token. The workflow authenticates with that token, so you store no long-lived cloud credential in your repository.

> [!NOTE]
>
> This page builds on the [GitHub Actions setup](/docs/en/github-actions#setup). It assumes you already know the workflow file and the `anthropics/claude-code-action` step, and covers only what a cloud provider changes.

## Choose your provider

The Claude Code GitHub Action supports three providers, and the setup steps below differ only in the cloud-side configuration. Use the one where your organization already has Claude model access. You tell the Claude Code GitHub Action which provider to use with one input in the `anthropics/claude-code-action` step's `with:` block:

* **Amazon Bedrock**: `use_bedrock: "true"`
* **Google Cloud's Agent Platform**: `use_vertex: "true"`
* **Microsoft Foundry**: `use_foundry: "true"`

The complete workflow examples under [Set up the integration](#set-up-the-integration) already include the input for each provider.

## Prerequisites

Before you start, you need:

* Admin access to the repository where the Claude Code GitHub Action runs, to install a GitHub App and add secrets
* Permission to create identity resources in your cloud account: IAM roles and OIDC identity providers on AWS, Workload Identity Federation resources and service accounts on Google Cloud, or Microsoft Entra applications on Azure
* Claude model access on your provider:
  * **Amazon Bedrock**: access granted to Claude models. Cross-region inference profiles, such as the `us.` model IDs in this page's examples, need access granted in every region of their region group. See [Claude Code on Amazon Bedrock](/docs/en/amazon-bedrock)
  * **Google Cloud's Agent Platform**: a project with the Agent Platform API enabled and access to Claude models. See [Claude Code on Google Cloud's Agent Platform](/docs/en/google-vertex-ai)
  * **Microsoft Foundry**: a Foundry resource with a Claude model deployment. See [Claude Code on Microsoft Foundry](/docs/en/microsoft-foundry)

## Set up the integration

Beyond the prerequisites, you create a GitHub identity for the Claude Code GitHub Action, the cloud-side trust configuration, the repository secrets, and the workflow file. The steps below walk through each.

**1. Choose a GitHub identity**

The Claude Code GitHub Action pushes commits and posts comments through a GitHub identity. With a cloud provider, you choose the identity:

* **Official [Claude GitHub App](https://github.com/apps/claude)**: install it on the repository, or skip to the next step if it's already installed
* **Custom GitHub App**: create your own app when you want only the three permissions the Claude Code GitHub Action uses rather than the [official app's full set](/docs/en/github-actions#github-app-permissions)
* **GitHub's automatic `GITHUB_TOKEN`**: no app to create or install, but GitHub doesn't trigger your CI workflows on commits made with it

The workflow examples in the fourth step authenticate with a custom app. That step also says what to change for the other two options.

To create a custom app, [register a new GitHub App](https://docs.github.com/en/apps/creating-github-apps/registering-a-github-app/registering-a-github-app) with webhooks disabled, since this integration doesn't use them. Grant it three repository permissions:

* **Contents**: read and write
* **Issues**: read and write
* **Pull requests**: read and write

After registering the app, generate a private key and keep the downloaded `.pem` file, note the App ID from the app's settings page, and [install the app](https://docs.github.com/en/apps/using-github-apps/installing-your-own-github-app) on the repository where the Claude Code GitHub Action runs. You add the key and the ID as secrets in the third step.

**2. Configure cloud authentication**

Configure your cloud to trust the OIDC token that GitHub issues to the workflow, so each workflow run gets short-lived cloud credentials. The bullets in each tab summarize what to create, and each tab links the cloud vendor's own guide for the console-level steps.

> [tab] Amazon Bedrock
>
> Create the trust configuration in your AWS account, following the [AWS guide to creating OIDC identity providers](https://docs.aws.amazon.com/IAM/latest/UserGuide/id_roles_providers_create_oidc.html):
>
> * Add a GitHub OIDC identity provider with provider URL `https://token.actions.githubusercontent.com` and audience `sts.amazonaws.com`
> * Create an IAM role trusted by that provider as a web identity, and attach the scoped invocation policy from [IAM configuration](/docs/en/amazon-bedrock#iam-configuration), which grants `bedrock:InvokeModel`, `bedrock:InvokeModelWithResponseStream`, `bedrock:ListInferenceProfiles`, and `bedrock:GetInferenceProfile`, along with two `aws-marketplace` subscription actions
> * Limit the role's trust policy to your repository with a subject condition such as `repo:your-org/your-repo:*`. See [GitHub's OIDC hardening guide](https://docs.github.com/en/actions/deployment/security-hardening-your-deployments/about-security-hardening-with-openid-connect) for the claim format
>
> Note the role's ARN. You add it as a secret in the next step.

> [tab] Google Cloud's Agent Platform
>
> Set up the trust configuration in a Google Cloud project dedicated to Claude Code, following the [Workload Identity Federation documentation](https://cloud.google.com/iam/docs/workload-identity-federation):
>
> * Enable the IAM, Resource Manager, Service Account Credentials, Security Token Service, and [Agent Platform](/docs/en/google-vertex-ai#1-enable-agent-platform-api) APIs. Then [request model access](/docs/en/google-vertex-ai#2-request-model-access) in that project.
> * Create a Workload Identity Pool with a GitHub OIDC provider whose issuer is `https://token.actions.githubusercontent.com`, and add an attribute condition that limits the pool to your repository
> * Create a dedicated service account with a [custom role](/docs/en/google-vertex-ai#iam-configuration) that has only the `aiplatform.endpoints.predict` permission, and allow the pool to impersonate it
>
> Note the provider's full resource name and the service account's email address. You add them as secrets in the next step.

> [tab] Microsoft Foundry
>
> Create a Microsoft Entra application with a federated credential for your repository, following [Microsoft's guide to authenticating from GitHub Actions](https://learn.microsoft.com/en-us/azure/developer/github/connect-from-azure-openid-connect):
>
> * Register a Microsoft Entra application and add a federated identity credential that trusts tokens GitHub issues to your repository. A user-assigned managed identity works in place of an application. Both have the client ID you note below
> * Assign the application the `Foundry User` role on your Foundry resource. See [Azure RBAC configuration](/docs/en/microsoft-foundry#azure-rbac-configuration) for the other built-in role and custom roles
>
> Note the application's client ID, your tenant ID, and your subscription ID. You add them as secrets in the next step.

**3. Add repository secrets**

In the repository where the Claude Code GitHub Action runs, add the secrets for your provider, plus the two app secrets if you created a custom GitHub App in the first step. See GitHub's guide to [using secrets in GitHub Actions](https://docs.github.com/en/actions/security-guides/using-secrets-in-github-actions).

| Secret | Needed for | Value |
| - | - | - |
| `AWS_ROLE_TO_ASSUME` | Amazon Bedrock | The ARN of the IAM role |
| `GCP_WORKLOAD_IDENTITY_PROVIDER` | Google Cloud's Agent Platform | The provider's full resource name |
| `GCP_SERVICE_ACCOUNT` | Google Cloud's Agent Platform | The service account's email address |
| `AZURE_CLIENT_ID` | Microsoft Foundry | The Entra application's client ID |
| `AZURE_TENANT_ID` | Microsoft Foundry | Your Microsoft Entra tenant ID |
| `AZURE_SUBSCRIPTION_ID` | Microsoft Foundry | Your Azure subscription ID |
| `APP_ID` | Custom GitHub App | The GitHub App's ID |
| `APP_PRIVATE_KEY` | Custom GitHub App | The contents of the `.pem` private key file |

**4. Create the workflow file**

Create a workflow file for your provider, such as `.github/workflows/claude.yml`. Each example responds to `@claude` mentions, authenticates to GitHub with a custom app, and includes the `id-token: write` permission, which GitHub requires to issue the OIDC token that your cloud provider exchanges for credentials.

If you chose a different GitHub identity in the first step, adjust the example:

* **Official Claude GitHub App**: delete the Generate GitHub App token step and the `github_token` line
* **GitHub's automatic token**: delete the token-generation step and change the `github_token` line to `github_token: ${{ secrets.GITHUB_TOKEN }}`

> [!WARNING]
>
> On public repositories, a comment containing the trigger phrase from any user starts this workflow. The credential steps run before the Claude Code GitHub Action checks the commenter's write access, so the action rejects unauthorized users only after the workflow has generated an App token and signed in to your cloud provider, which leaves audit-log entries and consumes Actions minutes. To avoid those runs, add a step that verifies the commenter's write access before the credential steps.

> [tab] Amazon Bedrock
>
> Replace the `aws-region` value with your own. The credentials step exports it as `AWS_REGION` for the rest of the job.
>
> ```yaml theme={null}
> name: Claude PR Action
>
> permissions:
>   contents: write
>   pull-requests: write
>   issues: write
>   id-token: write
>
> on:
>   issue_comment:
>     types: [created]
>   pull_request_review_comment:
>     types: [created]
>   issues:
>     types: [opened]
>
> jobs:
>   claude-pr:
>     if: |
>       (github.event_name == 'issue_comment' && contains(github.event.comment.body, '@claude')) ||
>       (github.event_name == 'pull_request_review_comment' && contains(github.event.comment.body, '@claude')) ||
>       (github.event_name == 'issues' && (contains(github.event.issue.body, '@claude') || contains(github.event.issue.title, '@claude')))
>     runs-on: ubuntu-latest
>     steps:
>       - name: Checkout repository
>         uses: actions/checkout@v6
>
>       - name: Generate GitHub App token
>         id: app-token
>         uses: actions/create-github-app-token@v2
>         with:
>           app-id: ${{ secrets.APP_ID }}
>           private-key: ${{ secrets.APP_PRIVATE_KEY }}
>
>       - name: Configure AWS Credentials (OIDC)
>         uses: aws-actions/configure-aws-credentials@v4
>         with:
>           role-to-assume: ${{ secrets.AWS_ROLE_TO_ASSUME }}
>           aws-region: us-west-2
>
>       - uses: anthropics/claude-code-action@v1
>         with:
>           github_token: ${{ steps.app-token.outputs.token }}
>           use_bedrock: "true"
>           claude_args: '--model us.anthropic.claude-sonnet-4-6'
> ```
>
> > [!TIP]
> >
> > Bedrock model IDs include a cross-region inference profile prefix such as `us.`. Use the prefix for the region group where you granted model access.

> [tab] Google Cloud's Agent Platform
>
> Replace the `CLOUD_ML_REGION` value with your own. You don't need to hardcode the project ID, because the workflow reads it from the `auth` step's output.
>
> The `auth` step writes a credentials file into the checkout. To keep it out of commits, add `gha-creds-*.json` to the `.gitignore` file on each branch that Claude commits to.
>
> ```yaml theme={null}
> name: Claude PR Action
>
> permissions:
>   contents: write
>   pull-requests: write
>   issues: write
>   id-token: write
>
> on:
>   issue_comment:
>     types: [created]
>   pull_request_review_comment:
>     types: [created]
>   issues:
>     types: [opened]
>
> jobs:
>   claude-pr:
>     if: |
>       (github.event_name == 'issue_comment' && contains(github.event.comment.body, '@claude')) ||
>       (github.event_name == 'pull_request_review_comment' && contains(github.event.comment.body, '@claude')) ||
>       (github.event_name == 'issues' && (contains(github.event.issue.body, '@claude') || contains(github.event.issue.title, '@claude')))
>     runs-on: ubuntu-latest
>     steps:
>       - name: Checkout repository
>         uses: actions/checkout@v6
>
>       - name: Generate GitHub App token
>         id: app-token
>         uses: actions/create-github-app-token@v2
>         with:
>           app-id: ${{ secrets.APP_ID }}
>           private-key: ${{ secrets.APP_PRIVATE_KEY }}
>
>       - name: Authenticate to Google Cloud
>         id: auth
>         uses: google-github-actions/auth@v2
>         with:
>           workload_identity_provider: ${{ secrets.GCP_WORKLOAD_IDENTITY_PROVIDER }}
>           service_account: ${{ secrets.GCP_SERVICE_ACCOUNT }}
>
>       - uses: anthropics/claude-code-action@v1
>         with:
>           github_token: ${{ steps.app-token.outputs.token }}
>           use_vertex: "true"
>           claude_args: '--model claude-sonnet-5'
>         env:
>           ANTHROPIC_VERTEX_PROJECT_ID: ${{ steps.auth.outputs.project_id }}
>           CLOUD_ML_REGION: us-east5
> ```

> [tab] Microsoft Foundry
>
> Replace `your-resource-name` with your Foundry resource name. Claude Code builds the endpoint URL from it. The `azure/login` step signs in with the workflow's OIDC token, and Claude Code picks up the credentials through the Azure [default credential chain](https://learn.microsoft.com/en-us/azure/developer/javascript/sdk/authentication/credential-chains#defaultazurecredential-overview).
>
> ```yaml theme={null}
> name: Claude PR Action
>
> permissions:
>   contents: write
>   pull-requests: write
>   issues: write
>   id-token: write
>
> on:
>   issue_comment:
>     types: [created]
>   pull_request_review_comment:
>     types: [created]
>   issues:
>     types: [opened]
>
> jobs:
>   claude-pr:
>     if: |
>       (github.event_name == 'issue_comment' && contains(github.event.comment.body, '@claude')) ||
>       (github.event_name == 'pull_request_review_comment' && contains(github.event.comment.body, '@claude')) ||
>       (github.event_name == 'issues' && (contains(github.event.issue.body, '@claude') || contains(github.event.issue.title, '@claude')))
>     runs-on: ubuntu-latest
>     steps:
>       - name: Checkout repository
>         uses: actions/checkout@v6
>
>       - name: Generate GitHub App token
>         id: app-token
>         uses: actions/create-github-app-token@v2
>         with:
>           app-id: ${{ secrets.APP_ID }}
>           private-key: ${{ secrets.APP_PRIVATE_KEY }}
>
>       - name: Authenticate to Azure
>         uses: azure/login@v2
>         with:
>           client-id: ${{ secrets.AZURE_CLIENT_ID }}
>           tenant-id: ${{ secrets.AZURE_TENANT_ID }}
>           subscription-id: ${{ secrets.AZURE_SUBSCRIPTION_ID }}
>
>       - uses: anthropics/claude-code-action@v1
>         with:
>           github_token: ${{ steps.app-token.outputs.token }}
>           use_foundry: "true"
>           claude_args: '--model claude-sonnet-5'
>         env:
>           ANTHROPIC_FOUNDRY_RESOURCE: your-resource-name
> ```
>
> > [!TIP]
> >
> > Use a model ID that matches a Claude deployment in your Foundry resource. See [Claude Code on Microsoft Foundry](/docs/en/microsoft-foundry#4-pin-model-versions) for model configuration and version pinning.

With any provider, you can bound run length and cost by adding `--max-turns` to `claude_args`. See [Manage costs](/docs/en/github-actions#manage-costs).

**5. Test the setup**

Mention `@claude` in an issue or PR comment, then watch the run in the repository's Actions tab. Claude replies in a comment on the same issue or PR.

## Troubleshooting

A failing run usually breaks in one of two places:

* **Authentication errors**: usually an OIDC misconfiguration. Check that the workflow includes the `id-token: write` permission, that the trust configuration's repository condition matches your repository exactly, and that the secret names in your workflow match the ones you added
* **Trigger and CI problems**: these behave the same as when the Claude Code GitHub Action calls the Claude API. See the main page's [troubleshooting section](/docs/en/github-actions#troubleshooting) and the Claude Code GitHub Action's [FAQ](https://github.com/anthropics/claude-code-action/blob/main/docs/faq.md)

## What's next

* [Claude Code GitHub Actions](/docs/en/github-actions) for examples, parameters, and best practices
* [Claude Code on Amazon Bedrock](/docs/en/amazon-bedrock) for Bedrock model IDs and regions
* [Claude Code on Google Cloud's Agent Platform](/docs/en/google-vertex-ai) for Agent Platform model IDs and regions
* [Claude Code on Microsoft Foundry](/docs/en/microsoft-foundry) for Foundry model and endpoint configuration