# Claude Code with GitHub Enterprise Server
Source: https://code.claude.com/docs/en/github-enterprise-server

Connect Claude Code to your self-hosted GitHub Enterprise Server instance for cloud sessions, code review, and plugin marketplaces.

> [!NOTE]
>
> GitHub Enterprise Server support is available for Team and Enterprise plans.

GitHub Enterprise Server (GHES) support lets your organization use Claude Code with repositories hosted on your self-managed GitHub instance instead of github.com. Once an Owner connects your GHES instance, developers can run cloud sessions and get automated code reviews without any per-repository configuration. Plugin marketplaces hosted on your instance are also supported; credential requirements vary by surface, as described in [Plugin marketplaces on GHES](#plugin-marketplaces-on-ghes).

For repositories on github.com, see [Use Claude Code in the cloud](/docs/en/claude-code-on-the-web) and [Code Review](/docs/en/code-review). To run Claude in your own CI infrastructure, see [GitHub Actions](/docs/en/github-actions). To run cloud sessions on GitHub Enterprise Cloud with data residency, have an Owner follow the [admin setup](#admin-setup) and enter your enterprise's hostname, such as `acme.ghe.com`.

## What works with GitHub Enterprise Server

The table below shows which Claude Code features support GHES and any differences from github.com behavior.

| Feature | GHES support | Notes |
| :- | :- | :- |
| Cloud sessions | ✅ Supported | An Owner connects the GHES instance once; developers use `claude --cloud` or [claude.ai/code](https://claude.ai/code) |
| Code Review | ✅ Supported | Same automated PR reviews as github.com |
| Claude Security | ✅ Supported | Available in public beta for Enterprise plans at [claude.ai/security](https://claude.ai/security) |
| Teleport sessions | ✅ Supported | Move sessions between cloud and terminal with `--teleport` |
| Plugin marketplaces | ✅ Supported | Credential requirements differ by surface. See [Plugin marketplaces on GHES](#plugin-marketplaces-on-ghes) |
| Contribution metrics | ❌ Not supported | Requires repositories hosted on github.com. The [analytics dashboard](/docs/en/analytics) still shows usage metrics for work in GHES repositories |
| GitHub Actions | ✅ Supported | Requires manual workflow setup; `/install-github-app` is github.com only |
| GitHub MCP server | ❌ Not supported | The GitHub MCP server does not work with GHES instances |

## Admin setup

An Owner connects your GHES instance to Claude Code once. You need the Owner or Primary Owner role in your Claude organization and permission to create GitHub Apps on your GHES instance.

The guided setup generates a GitHub App manifest and redirects you to your GHES instance to create the app in one click. If your environment blocks the redirect flow, an [alternative manual setup](#manual-setup) is available.

**1. Open Git providers settings**

Go to [**Organization settings > Git providers**](https://claude.ai/admin-settings/source-control#github-enterprise) and find the GitHub Enterprise section.

**2. Start the guided setup**

Click **Connect**, or **Add instance** if an instance is already connected, then select **Set up automatically**. Enter a display name of up to 20 characters for the connection and your GHES hostname, for example `github.example.com`. If your GHES instance uses a self-signed or private certificate authority, paste the CA certificate in the optional field.

**3. Create the GitHub App**

Click **Continue to GitHub Enterprise**. Your browser redirects to your GHES instance with a pre-filled app manifest. Review the configuration and click **Create GitHub App**. GHES redirects you back to Claude with the app credentials stored automatically.

**4. Install the app on your repositories**

From the GitHub App page on your GHES instance, install the app on the repositories or organizations you want Claude to access. You can start with a subset and add more later.

**5. Enable Code Review**

Go to [**Organization settings > Claude Ship**](https://claude.ai/admin-settings/claude-ship#code-review) and enable [Code Review](/docs/en/code-review-setup) for your GHES repositories using the same configuration as github.com.

### GitHub App permissions

The manifest configures the GitHub App with the permissions and webhook events below, which together cover cloud sessions, Code Review, Claude Security, and plugin marketplaces:

| Permission | Access | Used for |
| :- | :- | :- |
| Contents | Read and write | Cloning repositories and pushing branches |
| Pull requests | Read and write | Creating PRs and posting review comments |
| Issues | Read and write | Responding to issue mentions |
| Checks | Read and write | Posting Code Review check runs |
| Actions | Read | Reading CI status for auto-fix |
| Commit statuses | Read | Reading CI status from providers that report commit statuses instead of check runs |
| Repository hooks | Read and write | Creating a webhook on a plugin marketplace repository when the **Sync automatically** setting is turned on for a marketplace on the [**Marketplaces** tab or page in claude.ai's **Organization settings**](https://claude.ai/admin-settings/skills?tab=marketplaces) |
| Merge queues | Read | Reading the commits in a merge queue and receiving `merge_group` events |
| Metadata | Read | Required by GitHub for all apps |
| Organization members | Read | Matching the Claude GitHub App on github.com, which uses it to check a connecting user's organization role when linking an installation |

An app that the guided setup creates subscribes to `pull_request`, `issue_comment`, `pull_request_review_comment`, `pull_request_review`, `pull_request_review_thread`, `push`, `check_run`, `check_suite`, `status`, `merge_group`, and `release` events. If your GHES instance doesn't offer the Merge queues permission or the `merge_group` event, create the app with the [manual setup](#manual-setup) and omit both. Cloud sessions, Code Review, Claude Security, and plugin marketplaces work without them.

### Update an existing app

If your GitHub App is missing any of the [permissions or events](#github-app-permissions), add them in the app's settings on your GHES instance. GitHub then asks an owner of each installation to approve the new permissions, and the installation keeps its old permissions until they do.

### Manual setup

If the guided redirect flow is blocked by your network configuration, click **Connect** or **Add instance**, then select **Add manually** instead of **Set up automatically**. Create a GitHub App on your GHES instance with the [permissions and events above](#github-app-permissions), then enter the connection details in the form: a display name, your GHES hostname and optional port, and the app's ID, client ID, client secret, webhook secret, and private key. The form also accepts an optional custom CA certificate and read replica hostnames.

Claude generates the app's webhook URL when you save the connection. After you click **Add configuration**, open the connection's **More options** menu, select **Copy webhook URL**, and paste the URL into the app's webhook settings on your GHES instance. Use the same webhook secret you entered in the form.

### Network requirements

For Anthropic-hosted sessions, your GHES instance must be reachable from Anthropic infrastructure so Claude can clone repositories and post review comments. If your GHES instance is behind a firewall, allowlist Anthropic's [outbound IP addresses](https://platform.claude.com/docs/en/api/ip-addresses#outbound-ip-addresses).

By default, sessions in a [self-hosted environment](/docs/en/self-hosted-environments-deploy#configure-git) clone from inside your network instead. Hosted pre-session flows, such as the repository picker, run on Anthropic's side before a session starts, so keep your GHES instance reachable from Anthropic infrastructure for self-hosted sessions too.

## Developer workflow

Claude Code detects your GHES hostname automatically from the git remote in your working directory.

Clone a repository from your GHES instance, replacing `github.example.com` and the repository path with your GHES hostname and repository:

```bash theme={null}
git clone git@github.example.com:platform/api-service.git
cd api-service
```

Then start a cloud session. Claude detects the GHES host from your git remote and routes the session through your organization's configured instance:

```bash theme={null}
claude --cloud "Add retry logic to the payment webhook handler"
```

The session clones your repository from GHES and pushes changes back to a branch. Monitor progress at [claude.ai/code](https://claude.ai/code). See [Use Claude Code in the cloud](/docs/en/claude-code-on-the-web) for the full cloud session workflow including diff review, auto-fix, and cloud scheduled tasks.

### Teleport sessions to your terminal

Pull a cloud session into your local terminal with `claude --teleport`. Teleport verifies you're in a checkout of the same GHES repository before loading the session history. See [teleport requirements](/docs/en/claude-code-on-the-web#teleport-requirements) for details.

## Plugin marketplaces on GHES

Host plugin marketplaces on your GHES instance to distribute internal tooling across your organization. The marketplace structure is identical to github.com-hosted marketplaces, but installation works differently depending on where you add the marketplace, and credentials differ across surfaces:

| Surface | How installation works | What each user needs |
| :- | :- | :- |
| Claude Code CLI and desktop | Claude Code clones the marketplace repository using the machine's existing git credentials | Git access to your GHES host from their machine |
| Managed settings (`extraKnownMarketplaces`) | Claude Code registers the entry and clones the repository using the machine's existing git credentials | Git access to your GHES host from their machine |
| claude.ai organization plugin settings | Anthropic's backend fetches and syncs the repository using the GitHub App from [admin setup](#admin-setup) | Nothing per user once added |
| claude.ai user settings | Anthropic's backend fetches the repository using the submitting user's GitHub Enterprise connection | Their own GitHub Enterprise account [connected to Claude](#marketplace-add-on-claude-ai-fails-with-a-github-access-error) |
| Cloud sessions | Cloud sessions clone marketplaces inside the session sandbox. The sandbox can reach your GHES instance only when the session's repository is on that same instance, and its git credentials are scoped to the session's repositories | Not reliable for GHES-hosted marketplaces: a different host than the session's repository is not reachable, and even same-instance installs can fail. Use the CLI, managed settings, or claude.ai instead |

To add a GHES marketplace in the claude.ai organization plugin settings, you need the following:

* The Owner role in your Claude organization, or a Claude Enterprise [custom role](https://support.claude.com/en/articles/13930452-manage-custom-roles-on-enterprise-plans) whose **Libraries** permission is **Can manage**
* Your own GitHub Enterprise account [connected to Claude](#marketplace-add-on-claude-ai-fails-with-a-github-access-error), with read access to the marketplace repository
* The [GitHub App](#admin-setup) installed on the marketplace repository

When you add the marketplace, select your GHES instance as the source.

### Add a GHES marketplace

The `owner/repo` shorthand always resolves to github.com. For GHES-hosted marketplaces, use the full git URL, replacing `github.example.com` and the repository path with your own. HTTPS URLs are recommended:

```bash theme={null}
/plugin marketplace add https://github.example.com/platform/claude-plugins.git
```

SSH URLs work if the machine already trusts your GHES host:

```bash theme={null}
/plugin marketplace add git@github.example.com:platform/claude-plugins.git
```

Claude Code runs git non-interactively and rejects SSH connections to hosts that are not in the machine's `known_hosts` file. An HTTPS URL with a git credential helper avoids the `known_hosts` requirement.

See [Create and distribute a plugin marketplace](/docs/en/plugins/create-marketplace) for the full guide to building marketplaces.

### Pre-register GHES marketplaces with managed settings

To give developers a GHES marketplace without manual setup, add it to the [`extraKnownMarketplaces` setting](/docs/en/settings-reference#extraknownmarketplaces) in [managed settings](/docs/en/managed-settings#delivery-mechanisms). Use a full git URL, because the `owner/repo` shorthand resolves to github.com. Prefer HTTPS, because SSH clones fail on machines that don't already trust your GHES host key.

This example registers a marketplace named `internal-tools`:

```json theme={null}
{
  "extraKnownMarketplaces": {
    "internal-tools": {
      "source": {
        "source": "git",
        "url": "https://github.example.com/platform/claude-plugins.git"
      }
    }
  }
}
```

Claude Code clones the repository with each machine's existing git credentials. If a machine lacks credentials, the clone fails without prompting for them, and the `/plugin` **Errors** tab shows why.

### Allowlist GHES marketplaces in managed settings

If your organization uses [managed settings](/docs/en/settings) to restrict which marketplaces developers can add, use the `hostPattern` source type to allow all marketplaces from your GHES instance without enumerating each repository. See [Delivery mechanisms](/docs/en/managed-settings#delivery-mechanisms) for file locations on each platform. Add the JSON to your `managed-settings.json` file or equivalent MDM policy:

```json theme={null}
{
  "strictKnownMarketplaces": [
    {
      "source": "hostPattern",
      "hostPattern": "^github\\.example\\.com$"
    }
  ]
}
```

See the [strictKnownMarketplaces](/docs/en/settings-reference#strictknownmarketplaces) and [extraKnownMarketplaces](/docs/en/settings-reference#extraknownmarketplaces) settings reference for the complete schema.

## Limitations

A few features behave differently on GHES than on github.com. The [feature table](#what-works-with-github-enterprise-server) summarizes support; this section covers the workarounds.

* **`/install-github-app` command**: follow the [admin setup](#admin-setup) flow on claude.ai instead. If you also want GitHub Actions workflows on GHES, adapt the [example workflow](https://github.com/anthropics/claude-code-action/blob/main/examples/claude.yml) manually.
* **GitHub MCP server**: in a session on your own machine, use the `gh` CLI configured for your GHES host instead. Run `gh auth login --hostname github.example.com` to authenticate, then Claude can use `gh` commands there.

## Troubleshooting

These fixes cover failed clones, marketplace adds, connections, and session starts on GHES.

### Cloud session fails to clone repository

If a cloud session stops with "Authentication failed while accessing the repository", you may not have connected your own GitHub Enterprise account. Connect it from the repository picker on [claude.ai/code](https://claude.ai/code), then start a new session.

If `claude --cloud` fails with a clone error, ask an Owner of your Claude organization to confirm the following:

* [Admin setup](#admin-setup) is complete, and its GitHub App is installed on the repository you're working in
* The hostname in [**Organization settings > Git providers**](https://claude.ai/admin-settings/source-control#github-enterprise) matches the hostname in your git remote

### Marketplace add fails with a policy error

If `/plugin marketplace add` is blocked for your GHES URL, your organization has restricted marketplace sources. Ask your admin to add a `hostPattern` entry for your GHES hostname in [managed settings](#allowlist-ghes-marketplaces-in-managed-settings).

### Marketplace add on claude.ai fails with a GitHub access error

If adding a GHES marketplace from your user settings fails with a generic error like "Marketplace couldn't be added", check your GitHub Enterprise connection first. This is what appears when your own GitHub Enterprise account is not connected to Claude, even if your organization's GHES instance is configured and other users are connected. The dialog does not point to the GitHub Enterprise connect flow, and the "Connect to GitHub" option on the Browse tab signs in to github.com, which does not grant access to GHES repositories.

Connect your GitHub Enterprise account in one of these places, then add the marketplace again:

* **Repository picker**: on [claude.ai/code](https://claude.ai/code), open the repository picker and select the connect option for your GHES instance.
* **Git providers page**: if you're an Owner, go to the GitHub section of [**Organization settings > Git providers**](https://claude.ai/admin-settings/source-control) and click the **Connect** or **Add organization** button. Select the GHES hostname in the **GitHub instance** dropdown, then click the **Connect** button.

To use the marketplace without connecting your own account, ask an Owner to add it in the [organization plugin settings](#plugin-marketplaces-on-ghes).

On other claude.ai surfaces, a "Repository not found. If it's private, GitHub access is required" error on a GHES marketplace usually indicates the same missing connection. Connect your GitHub Enterprise account through one of the paths above, then try again.

### GHES instance not reachable

If reviews or Anthropic-hosted cloud sessions time out, confirm your firewall allows inbound connections to your GHES instance from Anthropic's [outbound IP addresses](https://platform.claude.com/docs/en/api/ip-addresses#outbound-ip-addresses).

If a session in a [self-hosted environment](/docs/en/self-hosted-environments) can't clone, check that its runner can reach your GHES instance. For the repository picker and other hosted pre-session flows, see [Network requirements](#network-requirements).

### Connection test passes but a second test fails

When you test your GHES connection, you may see one of these messages about a second test, which connects the way Anthropic-hosted cloud sessions do:

* **`Connection test passed, but a second test failed.`**: if your instance is behind a firewall, allow all of Anthropic's [outbound IP addresses](https://platform.claude.com/docs/en/api/ip-addresses#outbound-ip-addresses), because the second test can use different addresses than the first
* **`Connection test passed, but a second test could not run.`**: try again in a few minutes

To test again, open the connection's **More options** menu in [**Organization settings > Git providers**](https://claude.ai/admin-settings/source-control#github-enterprise) and select **Test connection**.

### Session start fails with `Unable to get organization UUID`

Claude Code couldn't read a claude.ai organization from your credentials. Sign in with `/login` using an account in your Team or Enterprise organization, since GitHub Enterprise Server support is limited to those plans. See [Unable to get organization UUID](/docs/en/claude-code-on-the-web#unable-to-get-organization-uuid) for the causes and the other messages this state produces.

## Related resources

These pages cover the features referenced throughout this guide in more depth:

* [Use Claude Code in the cloud](/docs/en/claude-code-on-the-web): run Claude Code sessions on cloud infrastructure
* [Code Review](/docs/en/code-review): automated PR reviews
* [Plugin marketplaces](/docs/en/plugins/host-marketplace): build and distribute plugin catalogs
* [Analytics](/docs/en/analytics): track Claude Code usage across your organization
* [Managed settings](/docs/en/managed-settings): organization-wide policy configuration
* [Network configuration](/docs/en/network-config): firewall and IP allowlist requirements