# Claude Code GitLab CI/CD
Source: https://code.claude.com/docs/en/gitlab-ci-cd

Learn about integrating Claude Code into your development workflow with GitLab CI/CD

> [!NOTE]
>
> Claude Code for GitLab CI/CD is currently in beta. Features and functionality may evolve as we refine the experience.
>
> This integration is maintained by GitLab. For support, see the following [GitLab issue](https://gitlab.com/gitlab-org/gitlab/-/issues/573776).

> [!NOTE]
>
> This integration is built on top of the [Claude Code CLI and Agent SDK](/docs/en/agent-sdk/overview), enabling programmatic use of Claude in your CI/CD jobs and custom automation workflows.

## Why use Claude Code with GitLab?

* **Instant MR creation**: Describe what you need, and Claude proposes a complete MR with changes and explanation
* **Automated implementation**: Turn issues into working code with a single command or mention
* **Project-aware**: Claude follows your `CLAUDE.md` guidelines and existing code patterns
* **Simple setup**: Add one job to `.gitlab-ci.yml` and a masked CI/CD variable
* **Enterprise-ready**: Choose Claude API, Amazon Bedrock, or Google Cloud's Agent Platform to meet data residency and procurement needs
* **Secure by default**: Runs in your GitLab runners with your branch protection and approvals

## How it works

Claude Code uses GitLab CI/CD to run AI tasks in isolated jobs and commit results back via MRs:

1. **Event-driven orchestration**: GitLab listens for your chosen triggers (for example, a comment that mentions `@claude` in an issue, MR, or review thread). The job collects context from the thread and repository, builds prompts from that input, and runs Claude Code.

2. **Provider abstraction**: Use the provider that fits your environment:
   * Claude API (SaaS)
   * Amazon Bedrock (IAM-based access, cross-region options)
   * Google Cloud's Agent Platform (GCP-native, Workload Identity Federation)

Pick regional endpoints to reduce latency and meet data-sovereignty requirements while using existing cloud agreements.

## What can Claude do?

In a GitLab pipeline, Claude Code can:

* Create and update MRs from issue descriptions or comments
* Analyze performance regressions and propose optimizations
* Implement features directly in a branch, then open an MR
* Fix bugs and regressions identified by tests or comments
* Respond to follow-up comments to iterate on requested changes

## Setup

### Quick setup

The fastest way to get started is to add a minimal job to your `.gitlab-ci.yml` and set your API key as a masked variable.

1. **Add a masked CI/CD variable**
   * Go to **Settings** → **CI/CD** → **Variables**
   * Add `ANTHROPIC_API_KEY` (masked, protected as needed)

2. **Add a Claude job to `.gitlab-ci.yml`**

```yaml theme={null}
stages:
  - ai

claude:
  stage: ai
  image: node:24-alpine3.21
  # Adjust rules to fit how you want to trigger the job:
  # - manual runs
  # - merge request events
  # - web/API triggers when a comment contains '@claude'
  rules:
    - if: '$CI_PIPELINE_SOURCE == "web"'
    - if: '$CI_PIPELINE_SOURCE == "merge_request_event"'
  variables:
    GIT_STRATEGY: fetch
  before_script:
    - apk update
    - apk add --no-cache git curl bash
    - curl -fsSL https://claude.ai/install.sh | bash
    # The installer places claude in ~/.local/bin, which isn't on PATH in this image
    - export PATH="$HOME/.local/bin:$PATH"
  script:
    # Optional: start a GitLab MCP server if your setup provides one
    - /bin/gitlab-mcp-server || true
    # Use AI_FLOW_* variables when invoking via web/API triggers with context payloads
    - echo "$AI_FLOW_INPUT for $AI_FLOW_CONTEXT on $AI_FLOW_EVENT"
    - >
      claude
      -p "Task: ${AI_FLOW_INPUT:-'Review this MR and implement the requested changes'}"
      --permission-mode acceptEdits
      --allowedTools "Bash Read Edit Write mcp__gitlab"
      --debug
```

After adding the job and your `ANTHROPIC_API_KEY` variable, test by running the job manually from **CI/CD** → **Pipelines**, or trigger it from an MR to let Claude propose updates in a branch and open an MR if needed.

> [!NOTE]
>
> To run on Amazon Bedrock or Google Cloud's Agent Platform instead of the Claude API, see the [Using with Amazon Bedrock and Google Cloud](#using-with-amazon-bedrock-and-google-cloud) section below for authentication and environment setup.

### Manual setup (recommended for production)

If you prefer a more controlled setup or need enterprise providers:

1. **Configure provider access**:
   * **Claude API**: Create and store `ANTHROPIC_API_KEY` as a masked CI/CD variable
   * **Amazon Bedrock**: **Configure GitLab** → **AWS OIDC** and create an IAM role for Amazon Bedrock
   * **Google Cloud's Agent Platform**: **Configure Workload Identity Federation for GitLab** → **GCP**

2. **Add project credentials for GitLab API operations**:
   * Use `CI_JOB_TOKEN` by default, or create a Project Access Token with `api` scope
   * Store as `GITLAB_ACCESS_TOKEN` (masked) if using a PAT

3. **Add the Claude job to `.gitlab-ci.yml`**: use the [Quick setup](#quick-setup) job for the Claude API, or a provider job from [Configuration examples](#configuration-examples)

4. **(Optional) Enable mention-driven triggers**:
   * Add a project webhook for "Comments (notes)" to your event listener (if you use one)
   * Have the listener call the pipeline trigger API with variables like `AI_FLOW_INPUT` and `AI_FLOW_CONTEXT` when a comment contains `@claude`

## Example use cases

### Turn issues into MRs

In an issue comment:

```text wrap theme={null}
@claude implement this feature based on the issue description
```

Claude analyzes the issue and codebase, writes changes in a branch, and opens an MR for review.

### Get implementation help

In an MR discussion:

```text wrap theme={null}
@claude suggest a concrete approach to cache the results of this API call
```

Claude proposes changes, adds code with appropriate caching, and updates the MR.

### Fix bugs quickly

In an issue or MR comment:

```text wrap theme={null}
@claude fix the TypeError in the user dashboard component
```

Claude locates the bug, implements a fix, and updates the branch or opens a new MR.

## Using with Amazon Bedrock and Google Cloud

For enterprise environments, you can run Claude Code entirely on your cloud infrastructure with the same developer experience.

> [tab] Amazon Bedrock
>
> ### Prerequisites
>
> Before setting up Claude Code with Amazon Bedrock, you need:
>
> 1. An AWS account with Amazon Bedrock access to the desired Claude models
> 2. GitLab configured as an OIDC identity provider in AWS IAM
> 3. An IAM role with Amazon Bedrock permissions and a trust policy restricted to your GitLab project/refs
> 4. GitLab CI/CD variables for role assumption:
>    * `AWS_ROLE_TO_ASSUME` (role ARN)
>    * `AWS_REGION` (Amazon Bedrock region)
>
> ### Setup instructions
>
> Configure AWS to allow GitLab CI jobs to assume an IAM role via OIDC (no static keys).
>
> **Required setup:**
>
> 1. Enable Amazon Bedrock and request access to your target Claude models
> 2. Create an IAM OIDC provider for GitLab if not already present
> 3. Create an IAM role trusted by the GitLab OIDC provider, restricted to your project and protected refs
> 4. Attach least-privilege permissions for Amazon Bedrock invoke APIs
>
> Use the [Amazon Bedrock job example](#configuration-examples) to exchange the job's OIDC token for temporary AWS credentials at runtime.

> [tab] Google Cloud's Agent Platform
>
> ### Prerequisites
>
> Before setting up Claude Code with Google Cloud's Agent Platform, you need:
>
> 1. A Google Cloud project with:
>    * Google Cloud's Agent Platform API enabled
>    * Workload Identity Federation configured to trust GitLab OIDC
> 2. A dedicated service account with only the required Google Cloud's Agent Platform roles
> 3. GitLab CI/CD variables:
>    * `GCP_WORKLOAD_IDENTITY_PROVIDER` (provider resource name without the `//iam.googleapis.com/` prefix, such as `projects/123456789/locations/global/workloadIdentityPools/my-pool/providers/my-provider`)
>    * `GCP_SERVICE_ACCOUNT` (service account email)
>    * `GCP_PROJECT_ID` (Google Cloud project ID)
>
> ### Setup instructions
>
> Configure Google Cloud to allow GitLab CI jobs to impersonate a service account via Workload Identity Federation.
>
> **Required setup:**
>
> 1. Enable IAM Credentials API, STS API, and Google Cloud's Agent Platform API
> 2. Create a Workload Identity Pool and provider for GitLab OIDC
> 3. Create a dedicated service account with Google Cloud's Agent Platform roles
> 4. Grant the WIF principal permission to impersonate the service account
>
> Use the [Agent Platform job example](#configuration-examples) to authenticate without storing keys.

## Configuration examples

Below are ready-to-use snippets you can adapt to your pipeline.

### Amazon Bedrock job example (OIDC)

**Prerequisites:**

* Amazon Bedrock enabled with access to your chosen Claude model(s)
* GitLab OIDC configured in AWS with a role that trusts your GitLab project and refs
* IAM role with Amazon Bedrock permissions (least privilege recommended)

**Required CI/CD variables:**

* `AWS_ROLE_TO_ASSUME`: ARN of the IAM role for Amazon Bedrock access
* `AWS_REGION`: Amazon Bedrock region (for example, `us-west-2`)

GitLab mints the job's OIDC token from the `id_tokens:` block and exposes it as `GITLAB_OIDC_TOKEN`. Set `aud` to the audience value you configured on the IAM OIDC identity provider in AWS, for example your GitLab instance URL.

```yaml theme={null}
stages:
  - ai

claude-bedrock:
  stage: ai
  image: node:24-alpine3.21
  rules:
    - if: '$CI_PIPELINE_SOURCE == "web"'
  id_tokens:
    GITLAB_OIDC_TOKEN:
      aud: https://gitlab.example.com
  before_script:
    - apk add --no-cache bash curl jq git aws-cli
    - curl -fsSL https://claude.ai/install.sh | bash
    # The installer places claude in ~/.local/bin, which isn't on PATH in this image
    - export PATH="$HOME/.local/bin:$PATH"
    # Exchange the job's OIDC token for AWS credentials
    - export AWS_WEB_IDENTITY_TOKEN_FILE="/tmp/oidc_token"
    - printf "%s" "$GITLAB_OIDC_TOKEN" > "$AWS_WEB_IDENTITY_TOKEN_FILE"
    - >
      aws sts assume-role-with-web-identity
      --role-arn "$AWS_ROLE_TO_ASSUME"
      --role-session-name "gitlab-claude-$(date +%s)"
      --web-identity-token "file://$AWS_WEB_IDENTITY_TOKEN_FILE"
      --duration-seconds 3600 > /tmp/aws_creds.json
    - export AWS_ACCESS_KEY_ID="$(jq -r .Credentials.AccessKeyId /tmp/aws_creds.json)"
    - export AWS_SECRET_ACCESS_KEY="$(jq -r .Credentials.SecretAccessKey /tmp/aws_creds.json)"
    - export AWS_SESSION_TOKEN="$(jq -r .Credentials.SessionToken /tmp/aws_creds.json)"
  script:
    - /bin/gitlab-mcp-server || true
    - >
      claude
      -p "Task: ${AI_FLOW_INPUT:-'Implement the requested changes and open an MR'}"
      --permission-mode acceptEdits
      --allowedTools "Bash Read Edit Write mcp__gitlab"
      --debug
  variables:
    AWS_REGION: "us-west-2"
    CLAUDE_CODE_USE_BEDROCK: "1"
```

> [!NOTE]
>
> Model IDs for Amazon Bedrock include region-specific prefixes (for example, `us.anthropic.claude-sonnet-4-6`). Pass the desired model via your job configuration or prompt if your workflow supports it.

### Agent Platform job example (Workload Identity Federation)

**Prerequisites:**

* Google Cloud's Agent Platform API enabled in your GCP project
* Workload Identity Federation configured to trust GitLab OIDC
* A service account with Google Cloud's Agent Platform permissions

**Required CI/CD variables:**

* `GCP_WORKLOAD_IDENTITY_PROVIDER`: provider resource name without the `//iam.googleapis.com/` prefix, such as `projects/123456789/locations/global/workloadIdentityPools/my-pool/providers/my-provider`
* `GCP_SERVICE_ACCOUNT`: service account email
* `GCP_PROJECT_ID`: Google Cloud project ID
* `CLOUD_ML_REGION`: Google Cloud's Agent Platform region (for example, `us-east5`)

GitLab mints the job's OIDC token from the `id_tokens:` block and exposes it as `GITLAB_OIDC_TOKEN`. Set `aud` to the audience value you configured on the Workload Identity Pool provider, for example your GitLab instance URL. The job writes the token to a file, and the credential configuration's `credential_source` entry tells Google's auth libraries to read it from there. Setting `GOOGLE_APPLICATION_CREDENTIALS` to the credential configuration file makes it available to Claude Code through [Application Default Credentials](/docs/en/google-vertex-ai#3-configure-gcp-credentials).

```yaml theme={null}
stages:
  - ai

claude-vertex:
  stage: ai
  image: gcr.io/google.com/cloudsdktool/google-cloud-cli:slim
  rules:
    - if: '$CI_PIPELINE_SOURCE == "web"'
  id_tokens:
    GITLAB_OIDC_TOKEN:
      aud: https://gitlab.example.com
  before_script:
    - apt-get update && apt-get install -y git && apt-get clean
    - curl -fsSL https://claude.ai/install.sh | bash
    # The installer places claude in ~/.local/bin, which isn't on PATH in this image
    - export PATH="$HOME/.local/bin:$PATH"
    # Write the job's OIDC token where credential_source expects it
    - printf "%s" "$GITLAB_OIDC_TOKEN" > /tmp/oidc_token
    # Write the WIF credential configuration to a file (no downloaded keys)
    - |
      cat > /tmp/cred.json <<EOF
      {
        "type": "external_account",
        "audience": "//iam.googleapis.com/${GCP_WORKLOAD_IDENTITY_PROVIDER}",
        "subject_token_type": "urn:ietf:params:oauth:token-type:jwt",
        "token_url": "https://sts.googleapis.com/v1/token",
        "credential_source": {
          "file": "/tmp/oidc_token"
        },
        "service_account_impersonation_url": "https://iamcredentials.googleapis.com/v1/projects/-/serviceAccounts/${GCP_SERVICE_ACCOUNT}:generateAccessToken"
      }
      EOF
    # Expose the credentials to Claude Code via Application Default Credentials
    - export GOOGLE_APPLICATION_CREDENTIALS=/tmp/cred.json
    # Authenticate the gcloud CLI with the same credential configuration
    - gcloud auth login --cred-file=/tmp/cred.json
    - gcloud config set project "$GCP_PROJECT_ID"
  script:
    - /bin/gitlab-mcp-server || true
    - >
      CLOUD_ML_REGION="${CLOUD_ML_REGION:-us-east5}"
      claude
      -p "Task: ${AI_FLOW_INPUT:-'Review and update code as requested'}"
      --permission-mode acceptEdits
      --allowedTools "Bash Read Edit Write mcp__gitlab"
      --debug
  variables:
    CLOUD_ML_REGION: "us-east5"
    CLAUDE_CODE_USE_VERTEX: "1"
    ANTHROPIC_VERTEX_PROJECT_ID: "$GCP_PROJECT_ID"
```

> [!NOTE]
>
> With Workload Identity Federation, you do not need to store service account keys. Use repository-specific trust conditions and least-privilege service accounts.

## Best practices

### CLAUDE.md configuration

Create a `CLAUDE.md` file at the repository root to define coding standards, review criteria, and project-specific rules. Claude reads this file during runs and follows your conventions when proposing changes.

### Security considerations

**Never commit API keys or cloud credentials to your repository**. Always use GitLab CI/CD variables:

* Add `ANTHROPIC_API_KEY` as a masked variable (and protect it if needed)
* Use provider-specific OIDC where possible (no long-lived keys)
* Limit job permissions and network egress
* Review Claude's MRs like any other contributor

### Optimizing performance

* Keep `CLAUDE.md` focused and concise
* Provide clear issue/MR descriptions to reduce iterations
* Cache npm and package installs in runners where possible

### CI costs

When using Claude Code with GitLab CI/CD, be aware of associated costs:

* **GitLab Runner time**:
  * Claude runs on your GitLab runners and consumes compute minutes
  * See your GitLab plan's runner billing for details

* **API costs**:
  * Each Claude interaction consumes tokens based on prompt and response size
  * Token usage varies by task complexity and codebase size
  * See [Anthropic pricing](https://platform.claude.com/docs/en/about-claude/pricing) for details

* **Cost optimization tips**:
  * Use specific `@claude` commands to reduce unnecessary turns
  * Set appropriate `--max-turns` and job `timeout` values
  * Limit concurrency to control parallel runs

## Troubleshooting

### Claude not responding to @claude commands

* Verify your pipeline is being triggered (manually, MR event, or via a note event listener/webhook)
* Ensure your `ANTHROPIC_API_KEY` or cloud provider variables are present
* Check that the comment contains `@claude` (not `/claude`) and that your mention trigger is configured

### Job can't write comments or open MRs

* Ensure `CI_JOB_TOKEN` has sufficient permissions for the project, or use a Project Access Token with `api` scope
* Check the `mcp__gitlab` tool is enabled in `--allowedTools`
* Confirm the job runs in the context of the MR or has enough context via `AI_FLOW_*` variables

### Authentication errors

* **For Claude API**: Confirm `ANTHROPIC_API_KEY` is valid and unexpired
* **For Amazon Bedrock or Google Cloud's Agent Platform**: Verify OIDC/WIF configuration, role impersonation, and secret names; confirm region and model availability

## Advanced configuration

### Common parameters and variables

Control Claude Code runs in your jobs with these CLI flags, GitLab keywords, and variables:

* `-p`: provide instructions inline, for example `claude -p "Review this MR"`
* `--max-turns`: limit the number of back-and-forth iterations
* `timeout`: limit total job execution time with GitLab's job-level `timeout` keyword, for example `timeout: 30m`
* `ANTHROPIC_API_KEY`: required for the Claude API (not used for Amazon Bedrock or Google Cloud's Agent Platform)
* Provider-specific environment: `AWS_REGION`, project/region vars for Google Cloud's Agent Platform

> [!NOTE]
>
> Exact flags and parameters may vary by version of `@anthropic-ai/claude-code`. Run `claude --help` in your job to see supported options.

### Customizing Claude's behavior

You can guide Claude in two primary ways:

1. **CLAUDE.md**: Define coding standards, security requirements, and project conventions. Claude reads this during runs and follows your rules.
2. **Custom prompts**: Pass task-specific instructions via `-p` in the job. Use different prompts for different jobs (for example, review, implement, refactor).