# Keep Claude working toward a goal
Source: https://code.claude.com/docs/en/goal

Set a completion condition with /goal and Claude keeps working until it's met, a model judges it impossible, or an error you have to fix clears the goal.

The `/goal` command sets a completion condition and Claude keeps working toward it without you prompting each step. After each turn, a model checks whether the condition holds. If the model judges it not yet met, Claude starts another turn instead of returning control to you. The goal clears automatically once the condition is met, if the model judges the condition impossible to satisfy, or if a turn fails on [an error you have to fix](#errors-you-have-to-fix-clear-the-goal).

Use a goal for substantial work with a verifiable end state:

* Migrating a module to a new API until every call site compiles and tests pass
* Implementing a design doc until all acceptance criteria hold
* Splitting a large file into focused modules until each is under a size budget
* Working through a labeled issue backlog until the queue is empty

## Compare ways to keep a session running

Three approaches keep the current session running between prompts. Pick based on what should start the next turn:

| Approach | Next turn starts when | Stops when |
| :- | :- | :- |
| `/goal` | The previous turn finishes, or, in an interactive session, an [idle check-in](#background-work-defers-evaluation) or an [automatic retry](#other-errors-retry-or-pause-the-goal) comes due | A model confirms the condition is met or judges it impossible, or a turn fails on [an error you have to fix](#errors-you-have-to-fix-clear-the-goal), or you run [`/goal clear`](#clear-a-goal) |
| [`/loop`](/docs/en/scheduled-tasks#run-a-prompt-repeatedly-with-%2Floop) | A time interval elapses | You stop it, or [the loop ends on its own](/docs/en/scheduled-tasks#stop-a-loop) |
| [Stop hook](/docs/en/hooks-guide#prompt-based-hooks) | The previous turn finishes | Your own script or prompt decides |

`/goal` and a Stop hook both fire after every turn. `/goal` is a session-scoped shortcut: you type a condition and it's active for the current session only. A Stop hook lives in your settings file, applies to every session in its scope, and can run a script for deterministic checks or a prompt for model-evaluated ones.

[Auto mode](/docs/en/auto-mode-config) on its own approves tool calls within a single turn but doesn't start a new one. Claude stops when it judges the work done. `/goal` adds a separate evaluator that checks your condition after every turn, so completion is decided by a fresh model rather than the one doing the work. The two are complementary: auto mode removes per-tool prompts, and `/goal` removes per-turn prompts.

> [!TIP]
>
> The approaches above keep the current session running. You can also schedule work that runs independent of any open session, such as nightly tests or morning triage. See [scheduling options](/docs/en/scheduled-tasks#compare-scheduling-options) for cloud and Desktop scheduled tasks.

## Use `/goal`

One goal can be active per session. The same command sets, checks, and clears it depending on the argument.

### Set a goal

Run `/goal` followed by the condition you want satisfied. If a goal is already active, the new one replaces it.

```text theme={null}
/goal all tests in test/auth pass and the lint step is clean
```

Setting a goal starts a turn immediately, with the condition itself as the directive. You don't need to send a separate prompt. While the goal is active, a `◎ /goal active` indicator shows how long the goal has been running.

A goal doesn't change your permission mode. To let goal turns run unattended, run `/goal` in [auto mode](/docs/en/auto-mode-config). In [Manual mode](/docs/en/permission-modes), Claude still asks before tool calls that your settings don't already allow, such as the test command above.

While the goal is active, the transcript shows each verdict the evaluator returns, and you can press Ctrl+O to see the reason behind it. The status view also shows the most recent reason, so you can see what Claude is working toward next.

### Write an effective condition

The [evaluator](#how-evaluation-works) judges your condition against what Claude has surfaced in the conversation. It doesn't run commands or read files independently, so write the condition as something Claude's own output can demonstrate. "All tests in `test/auth` pass" works because Claude runs the tests and the result appears in the transcript for the evaluator to read.

A condition that holds up across many turns usually has:

* **One measurable end state**: a test result, a build exit code, a file count, an empty queue
* **A stated check**: how Claude should prove it, such as "`npm test` exits 0" or "`git status` is clean"
* **Constraints that matter**: anything that must not change on the way there, such as "no other test file is modified"

The condition can be up to 4,000 characters.

To bound how long a goal runs, include a turn or time clause in the condition, such as `or stop after 20 turns`.

### Check status

Run `/goal` with no arguments to see the current state.

```text theme={null}
/goal
```

If a goal is active, the status shows:

* The condition
* How long it has been running
* How many turns have been evaluated
* The current token spend
* The evaluator's most recent reason

The turn count and the most recent reason appear after the first evaluation has run.

If no goal is active but one was achieved or [ended by its own stop rule](#when-a-goal-ends-at-a-limit-in-its-condition) earlier in the session, the status in your terminal shows that goal's condition. You also see how it ended and its duration, turn count, and output tokens.

### Clear a goal

Run `/goal clear` to remove an active goal before it resolves.

```text theme={null}
/goal clear
```

Claude prints `Goal cleared:` followed by the condition to confirm, or `No goal set` if nothing was active.

`stop`, `off`, `reset`, `none`, and `cancel` are accepted as aliases for `clear`. Running `/clear` to start a new conversation also removes any active goal.

### Resume with an active goal

A goal that was still active when the session ended comes back when you [resume the session](/docs/en/sessions#resume-a-session) with `--continue`, `--resume`, or the [session picker](/docs/en/sessions#use-the-session-picker). Restoring from the `claude --resume` picker requires Claude Code v2.1.239 or later.

The goal's turn count and timer reset.

### Run non-interactively

`/goal` works in [non-interactive mode](/docs/en/headless), in the [desktop app](/docs/en/desktop), and through [Remote Control](/docs/en/remote-control).

To run a goal's loop in one invocation, use the `-p` flag as in this command, which adds [auto mode](/docs/en/permission-modes#eliminate-prompts-with-auto-mode) so Claude can edit files:

```bash theme={null}
claude -p "/goal CHANGELOG.md has an entry for every PR merged this week" --permission-mode auto
```

With the default text output, Claude's final response prints when the loop ends, so a goal that runs many turns can look stuck. Add `--output-format stream-json --verbose` to emit each message as the loop runs.

Interrupt the process with Ctrl+C to stop a non-interactive goal before it resolves.

## How evaluation works

`/goal` is a wrapper around a session-scoped [prompt-based Stop hook](/docs/en/hooks#prompt-based-hooks). Each time Claude finishes a turn, Claude Code sends the condition and the conversation so far to your configured [small fast model](/docs/en/model-config). The model returns one of three verdicts, each with a short reason:

* **Not yet met**: Claude keeps working and takes the reason as guidance for the next turn.
* **Met**: Claude Code clears the goal and records in the transcript that the goal was achieved or that it [ended at a limit in its condition](#when-a-goal-ends-at-a-limit-in-its-condition).
* **Impossible**: the evaluator judged that the condition can never be satisfied. Claude Code clears the goal and records a failed entry in the transcript along with the reason. You don't need to clear it yourself.

If Claude answers the evaluator several turns in a row without using a tool, Claude Code stops the loop and returns control to you with the goal still set. Evaluation resumes after your next prompt. The [hooks guide](/docs/en/hooks-guide#stop-hook-hits-the-block-cap) explains the underlying mechanism.

### When a goal ends at a limit in its condition

If you see `Goal ended by its own stop rule` in your terminal, the goal reached a limit or exit in its [condition](#write-an-effective-condition), such as `or stop after 20 turns`. The work may be unfinished, so read the reason under the message to see what's left. To have Claude continue, [set the goal again](#set-a-goal) with a new limit.

### When a turn fails

When a turn fails, Claude Code clears the goal if the error is one you have to fix. After any other error the goal stays set.

#### Errors you have to fix clear the goal

If a turn fails on an error that won't clear until you fix it, Claude Code clears the goal and prints a warning naming the cause. The warning starts with `Goal cleared after an unrecoverable error` and ends with `Run /goal again to continue`. Fix the cause, then [set the goal again](#set-a-goal) with `/goal <condition>`. Failures that clear the goal include:

* An authentication failure, when Claude Code manages its own credentials. When a host manages them for you, such as the desktop app or a [cloud session](/docs/en/claude-code-on-the-web), Claude Code leaves the goal active because the host restores access on its own.
* A disk too full for Claude Code to renew your claude.ai login, when Claude Code manages its own credentials. The warning shows `(disk full)`. [Free space on the disk holding the Claude Code config directory](/docs/en/errors#could-not-refresh-your-login-disk-full).
* An exhausted credit balance
* A context overflow that [auto-compaction](/docs/en/model-config#set-the-auto-compact-window) couldn't clear
* A model that isn't available

#### Other errors retry or pause the goal

After any other failure the goal stays set. In an interactive session on Claude Code v2.1.269 or later, Claude Code also prints a line naming the cause and either retries on its own or waits for you:

* **Retry**: after a failure that tends to clear on its own, such as an overloaded server or a dropped connection, a notice starting with `Goal still active` shows the wait before the next attempt. After three automatic retries, the goal pauses instead.
* **Pause**: after a failure that a retry would only repeat, such as an API rate limit, a claude.ai [usage limit](/docs/en/errors#youve-hit-your-session-limit), or a hook that ended the turn, a notice starting with `Goal paused` names the cause. If the session is [waiting to continue automatically when a usage limit resets](/docs/en/interactive-mode#wait-for-a-usage-limit-to-reset), Claude resumes work toward the goal then.

Send a message at any time to start the next turn immediately. To turn automatic retries off, set [`CLAUDE_CODE_GOAL_CHECKIN_MINUTES`](/docs/en/env-vars) to `0`, which also turns [check-ins](#background-work-defers-evaluation) off.

### Background work defers evaluation

If a subagent or a background shell command is still running when a turn ends, Claude Code skips the evaluation for that turn. It evaluates at the end of the next turn that finishes with no background work running. When the background work finishes, Claude Code delivers the result to Claude as a new turn, so you don't have to prompt.

Once background work has kept the goal waiting for 30 minutes, a check-in is due. In the check-in, Claude Code lists the running tasks and asks Claude to read their output, keep waiting if they're progressing, and fix or stop any that are stuck. After the first check-in, Claude Code waits twice as long before each later check-in, up to four times the first interval: with the default, 1 hour after the first check-in, then every 2 hours. Claude Code delivers a due check-in, the first one included, in one of two ways:

* **When a turn ends**: Claude Code delivers the check-in at the end of the next turn that finishes with the work still running. In a non-interactive session, such as one started with `-p`, this is the only way Claude Code delivers check-ins.
* **While the session is idle**: in an interactive session, Claude Code also starts a turn on its own to deliver the check-in instead of waiting for your next prompt. If the background work has stopped without reporting a result, Claude Code asks Claude to continue toward the goal. Claude Code starts at most three idle check-ins per goal between your prompts. In the third idle check-in, Claude Code says that idle check-ins are paused until you send another prompt. Before v2.1.246, idle check-ins were uncapped. Idle check-ins require Claude Code v2.1.236 or later.

Before v2.1.239, only idle check-ins backed off this way; a check-in delivered at a turn end recurred at the first interval.

To change the first interval, set [`CLAUDE_CODE_GOAL_CHECKIN_MINUTES`](/docs/en/env-vars). Claude Code uses your value in place of the 30-minute interval and scales the later intervals with it. Set it to `0` to turn off check-ins and [automatic retries](#other-errors-retry-or-pause-the-goal).

Check-ins require Claude Code v2.1.234 or later.

### Evaluation model and cost

To evaluate on a different model, set [`ANTHROPIC_DEFAULT_HAIKU_MODEL`](/docs/en/model-config#environment-variables).

> [!WARNING]
>
> Claude Code reads `ANTHROPIC_DEFAULT_HAIKU_MODEL` everywhere it uses the small fast model, not only for `/goal` evaluation. When you set it, Claude Code also resolves the [`haiku` alias](/docs/en/model-config#model-aliases) to that model and runs session title generation and some other background tasks on it.

The evaluator runs on whichever provider your session is configured for. It does not call tools, so it can only judge what Claude has already surfaced in the conversation.

> [!NOTE]
>
> Evaluation tokens are billed in addition to main-turn spend.

## Requirements

Claude Code makes `/goal` available under the same [workspace trust rule as hooks in settings files](/docs/en/permissions#what-runs-before-you-trust-a-folder), because the evaluator is part of the hooks system. `/goal` is also unavailable when [`disableAllHooks`](/docs/en/hooks#disable-or-remove-hooks) is `true` after settings precedence applies, or when [`allowManagedHooksOnly`](/docs/en/settings-reference#allowmanagedhooksonly) is set in managed settings.

## See also

* [Run a prompt repeatedly with `/loop`](/docs/en/scheduled-tasks#run-a-prompt-repeatedly-with-%2Floop): re-run on a time interval instead of toward a condition
* [Prompt-based hooks](/docs/en/hooks-guide#prompt-based-hooks): write your own Stop hook when you need custom evaluation logic
* [Auto mode](/docs/en/auto-mode-config): approve tool calls automatically so each goal turn runs unattended
* [Scheduling comparison](/docs/en/scheduled-tasks#compare-scheduling-options): run work on a schedule independent of any open session