# Run Claude Code programmatically
Source: https://code.claude.com/docs/en/headless

Use the Agent SDK to run Claude Code programmatically from the CLI, Python, or TypeScript.

The [Agent SDK](/docs/en/agent-sdk/overview) gives you the same tools, agent loop, and context management that power Claude Code. It's available as a CLI for scripts and CI/CD, or as [Python](/docs/en/agent-sdk/python) and [TypeScript](/docs/en/agent-sdk/typescript) packages for full programmatic control.

To run Claude Code in non-interactive mode, pass `-p` with your prompt and the [CLI options](/docs/en/cli-reference) you need:

```bash theme={null}
claude -p "Find and fix the bug in auth.py" --allowedTools "Read,Edit,Bash"
```

This page covers using the Agent SDK via the CLI (`claude -p`). For the Python and TypeScript SDK packages with structured outputs, tool approval callbacks, and native message objects, see the [full Agent SDK documentation](/docs/en/agent-sdk/overview).

## Basic usage

Add the `-p` (or `--print`) flag to any `claude` command to run it non-interactively. Not every [CLI option](/docs/en/cli-reference) combines with `-p`. Claude Code rejects `--bg`, and rejects `--cloud` with a task description, with an error naming the conflict; `--cloud` with a session ID and `-p` instead [queues a message into that cloud session](/docs/en/claude-code-on-the-web#send-follow-ups-from-the-cli) and exits. Options you'll combine with `-p` often include:

* `--continue` for [continuing conversations](#continue-conversations)
* `--allowedTools` for [auto-approving tools](#auto-approve-tools)
* `--output-format` for [structured output](#get-structured-output)

This example asks Claude a question about your codebase and prints the response:

```bash theme={null}
claude -p "What does the auth module do?"
```

Claude Code exits with code 0 on success and a non-zero code when the run fails. If you pass an invalid flag, Claude Code reports the error to stderr before the run starts. Some failures inside the run, such as missing authentication, print as the result on stdout.

### Start faster with bare mode

Add `--bare` to reduce startup time by skipping auto-discovery of your hooks, skills, custom commands, [subagents](/docs/en/sub-agents), MCP servers, auto memory, and CLAUDE.md. Without it, `claude -p` discovers and loads them as an interactive session would, including anything configured in the working directory or `~/.claude`.

In bare mode, Claude Code still reads settings files and their [permission rules](/docs/en/permissions#what-runs-before-you-trust-a-folder), but a hook in `~/.claude/settings.json` or an MCP server in the project's `.mcp.json` won't run. A directory you name with `--add-dir` is a special case: bare mode loads skills from its `.claude/skills/` folder, but still skips its `.claude/commands/` and `.claude/agents/` folders. [Skills from additional directories](/docs/en/skills#skills-from-additional-directories) covers what does and doesn't load.

> [!WARNING]
>
> If you omit `--bare`, `claude -p` runs the hooks in a project's `.claude/settings.json` and connects the MCP servers in its `.mcp.json`, even in a folder you've never trusted. You see no workspace trust dialog and no per-server approval prompt. To limit what a repository can run in a `-p` session, see [What runs before you trust a folder](/docs/en/permissions#what-runs-before-you-trust-a-folder).

This example runs a one-off summarize task in bare mode and pre-approves the Read tool so the call completes without a permission prompt. Set `ANTHROPIC_API_KEY` before running it, because bare mode doesn't use your subscription login:

```bash theme={null}
claude --bare -p "Summarize README.md" --allowedTools "Read"
```

To use the Anthropic API in bare mode, set `ANTHROPIC_API_KEY` in the environment, with a key created in the [Claude Console](https://platform.claude.com), or supply an `apiKeyHelper` in the `--settings` JSON. In this mode, Claude Code doesn't use your claude.ai login, your Console login, or the [`CLAUDE_CODE_OAUTH_TOKEN`](/docs/en/authentication#generate-a-long-lived-token) variable. Amazon Bedrock, Google Cloud's Agent Platform, and Microsoft Foundry continue to read their own provider credentials as usual.

In bare mode Claude has access to the Bash, file read, and file edit tools. Pass the context you need with a flag:

| To load | Use |
| - | - |
| System prompt additions | `--append-system-prompt`, `--append-system-prompt-file` |
| Settings | `--settings <file-or-json>` |
| MCP servers | `--mcp-config <file-or-json>` |
| [Custom agents](/docs/en/sub-agents#choose-the-subagent-scope) | `--agents <file-or-json>` |
| A plugin | `--plugin-dir <path>`, `--plugin-url <url>` |

Hooks still don't run in bare mode when you pass them with `--settings`, or in the [`hooks/hooks.json`](/docs/en/plugins/components#hooks) or [`hooks` manifest key](/docs/en/plugins/manifest-reference#hooks) of a plugin you load with a flag. [Agent SDK hook callbacks](/docs/en/agent-sdk/hooks) don't run either. Don't use bare mode for a run that needs these hooks.

Bare mode also limits what happens while the session runs:

* **MCP servers**: only servers supplied on the command line connect, for example with `--mcp-config`. In an interactive session, Claude Code also skips the automatic IDE connection unless you pass `--ide`.
* **System reminders**: Claude receives your prompts and the tool results without the [system reminders](/docs/en/glossary#system-reminder) Claude Code would add alongside them. For example, Claude isn't told when a file it edited earlier changes on disk, and it doesn't get the list of available skills, including skills from an `--add-dir` folder.
* **Background tasks**: Claude can't run background commands or background subagents, and the other features that [`CLAUDE_CODE_DISABLE_BACKGROUND_TASKS`](/docs/en/env-vars) turns off are off too. A command that reaches its [timeout](/docs/en/tools-reference#timeout-and-output-limits) stops instead of [moving to the background](/docs/en/tools-reference#background-commands).

Before v2.1.286, these limits held only partly: an interactive `--bare` session connected the MCP servers that a normal session would, every `--bare` session sent system reminders, and background tasks stayed available.

> [!NOTE]
>
> `--bare` is the recommended mode for scripted and SDK calls that don't need hooks, and will become the default for `-p` in a future release.

### Background tasks at exit

After Claude finishes its turn and stdin has closed, a `claude -p` run can stay open to wait for background work that Claude started.

By default, Claude Code stops background work 10 minutes after Claude's most recent turn and discards that work's partial results. Work can continue past this 10-minute cap while a [self-paced `/loop` wakeup](/docs/en/scheduled-tasks#let-claude-choose-the-interval) is pending or a [background command](/docs/en/tools-reference#background-commands) from the main conversation is running. To change the cap, set [`CLAUDE_CODE_PRINT_BG_WAIT_CEILING_MS`](/docs/en/env-vars) in milliseconds, or to `0` for no cap.

The run waits for background work such as background commands, subagents and workflows, Monitor watches, and pending `/loop` wakeups:

* **[Background commands](/docs/en/tools-reference#background-commands)**: for a command that the main conversation started, for example a dev server or a watch build, the run waits until the command exits or reaches its [time limit](/docs/en/tools-reference#time-limit-for-background-commands). Claude then takes one more turn with the outcome. While the command runs, the 10-minute cap doesn't end the wait.
* **Background [subagents](/docs/en/sub-agents) and workflows**: the run stays open until each one finishes or the 10-minute cap ends the wait.
* **[Monitor](/docs/en/tools-reference#monitor-tool) watches**: the run waits until the watch times out or the 10-minute cap ends the wait, whichever comes first. While it waits, Claude keeps responding to what the watch reports. By default, a watch times out five minutes after Claude starts it.
* **Pending wakeups**: if you use the default `--input-format text`, Claude Code waits for each [self-paced `/loop` wakeup](/docs/en/scheduled-tasks#let-claude-choose-the-interval) that Claude schedules. Wakeups continue until the [loop ends](/docs/en/scheduled-tasks#stop-a-loop), even past the 10-minute cap. To cap other background work while a wakeup is pending, set `CLAUDE_CODE_PRINT_BG_WAIT_CEILING_MS` explicitly, for example to `600000` for 10 minutes.

When stderr is a terminal and the run has waited five seconds, Claude Code prints a line to stderr that starts with `Waiting for background work to finish` and names the work. With [`json` or `stream-json` output](#get-structured-output), the line prints only when stdout isn't a terminal, so the JSON your script reads never carries it.

Background work can stop before it finishes or times out, for example:

* **Closed stdout**: if your program passes the `--input-format stream-json` flag and closes both stdin and stdout, background commands and Monitor watches can stop, with `Nothing reads the output any more` on stderr. To let them finish, keep reading stdout until the run exits.
* **Budget cap**: if you set a [`--max-budget-usd`](/docs/en/cli-reference#cli-flags) cap and the run reaches it, Claude Code stops the remaining background work instead of waiting.

#### Read answers when background work starts another turn

When background work starts another turn, the `result` field in `json` output contains only the last turn's text. On Claude Code v2.1.353 or later, the `earlier_results` array lists Claude's answers from earlier turns as strings, oldest first. Claude Code includes the array only when Claude answered in an earlier turn.

This command uses [jq](https://jqlang.org/) to print the earlier answers, then the last turn's text:

```bash theme={null}
claude -p "Run the test suite in the background and report the result" \
  --allowedTools "Bash" \
  --output-format json \
  | jq -r '.earlier_results[]?, .result'
```

With the default `text` output, Claude Code prints each turn's result. Before v2.1.295, it printed only the last turn's result.

#### Check whether `claude -p` stopped waiting for a subagent

If a `claude -p` run exits with code 0 but its answer is missing a background subagent's work, check stderr for a line that starts with `Background tasks still running`. That line means that Claude Code reached the [10-minute cap on waiting for background work](#background-tasks-at-exit) and stopped the work that the line names.

To make the run wait longer, raise the [`CLAUDE_CODE_PRINT_BG_WAIT_CEILING_MS`](/docs/en/env-vars) environment variable, for example `CLAUDE_CODE_PRINT_BG_WAIT_CEILING_MS=1800000 claude -p "<prompt>"` for 30 minutes.

#### Give a long subagent command more time

When a subagent's long command [moves to the background](/docs/en/tools-reference#foreground-commands-that-move-to-the-background) at its timeout, a `claude -p` run can exit with code 0 before the command finishes.

To raise the default timeout above the command's run time, set [`BASH_DEFAULT_TIMEOUT_MS`](/docs/en/env-vars), for example `BASH_DEFAULT_TIMEOUT_MS=300000 claude -p "<prompt>"` for five minutes. For a background subagent's command over 10 minutes, also raise the [10-minute cap](#background-tasks-at-exit).

#### MCP work when a non-interactive run ends

A `claude -p` run doesn't wait for MCP work in the background:

* **[MCP tasks](/docs/en/mcp#mcp-tasks-that-run-on-the-server)**: on a remote server the job goes on. To follow it again, [resume that session](/docs/en/mcp#exit-clear-or-resume-while-an-mcp-task-runs), not as a one-shot `claude -p "<prompt>"` run.
* **MCP calls that [automatic backgrounding](/docs/en/mcp#automatic-backgrounding-of-long-tool-calls) moved**: the call's result is lost.

### Stop a run with SIGTERM

If you stop a `claude -p` run with SIGTERM, for example with `kill` or from a process supervisor, Claude Code exits with code 143. Claude Code leaves the turn that was in progress unfinished and records no result for it. To end the turn instead, send SIGINT, or call the Agent SDK's `interrupt()`, before you stop the process.

On SIGTERM, Claude Code terminates the process tree of any Bash command that is still running. Claude Code then runs [`SessionEnd` hooks](/docs/en/hooks#sessionend) and exits. While exiting, Claude Code starts no new tool call, sends no new model request, and runs no hook other than `SessionEnd`. If the run was in the middle of a command or waiting on a permission prompt when the signal arrived, Claude Code handles that step as follows:

* **Running a command**: Claude Code records the command as killed in the session.
* **Waiting for an answer to a permission prompt**: if you send SIGTERM to the process, Claude Code leaves the prompt unanswered. If your program closes the session through the Agent SDK, the SDK ends Claude Code's input before sending any signal, and Claude Code cancels the prompt as soon as the input ends.

When you [resume the session](#continue-conversations), Claude Code leaves the interrupted turn as it is, and your next prompt drives the conversation. To have Claude Code continue the interrupted turn on resume instead, set [`CLAUDE_CODE_RESUME_INTERRUPTED_TURN=1`](/docs/en/env-vars).

### If the working directory is deleted

If the working directory of a `claude -p` or Agent SDK session is deleted mid-session, the session keeps running. When a turn starts while the directory is missing, Claude Code emits a [warning message](/docs/en/agent-sdk/typescript#sdkinformationalmessage) in `stream-json` output, and shell commands fail until the directory exists again.

### If a sandboxed command can't find your credentials

With the [Bash sandbox](/docs/en/sandboxing) on, commands such as `aws` or an SSH-signed `git commit` can fail in a `claude -p` run. In Claude Code v2.1.341 or later, the sandbox [hides common credential locations by default](/docs/en/sandbox-reference#credentials-hidden-by-default). If [retrying the command outside the sandbox](/docs/en/sandbox-setup#the-unsandboxed-retry-escape-hatch) needs approval and nobody is there to give it, the retry is denied.

To give the command access to your credentials, follow [A command says you aren't logged in](/docs/en/sandbox-troubleshooting#a-command-says-you-arent-logged-in) on the machine that runs the script.

## Examples

These examples highlight common CLI patterns. Where a command names a file such as `auth.py` or `build-error.txt`, substitute a file from your own project. In CI or other scripted environments, add [`--bare`](#start-faster-with-bare-mode) so Claude Code starts without loading your hooks, auto memory, or `CLAUDE.md`.

### Pipe data through Claude

Non-interactive mode reads stdin, so you can pipe data in and redirect the response out.

This example pipes a build log into Claude and writes the explanation to a file:

```bash theme={null}
cat build-error.txt | claude -p 'concisely explain the root cause of this build error' > output.txt
```

With `--output-format json`, the response payload includes `total_cost_usd` and a per-model cost breakdown, so scripted callers can track spend without consulting the [usage dashboard](/docs/en/costs). When you continue an earlier conversation with `--continue` or `--resume`, the run reports the conversation's whole total, [earlier runs' spend included](/docs/en/agent-sdk/cost-tracking#accumulate-costs-across-multiple-calls). Both figures are [client-side estimates](/docs/en/agent-sdk/cost-tracking) and can differ from your actual bill.

> [!NOTE]
>
> Piped stdin is capped at 10MB. If you exceed the cap, Claude Code exits with a clear error and a non-zero status. To work with larger inputs, write the content to a file and reference the file path in your prompt instead of piping it.

If Claude Code can't read stdin, for example because the process that started it disconnected its end, Claude Code prints a warning to stderr and continues with the prompt from the command line.

### Add Claude to a build script

You can wrap a non-interactive call in a script to use Claude as a project-specific linter or reviewer.

This `package.json` script pipes the diff against `main` into Claude and asks it to report typos. Piping the diff means Claude doesn't need Bash permission to read it, and the escaped double quotes keep the script portable to Windows:

```json theme={null}
{
  "scripts": {
    "lint:claude": "git diff main | claude -p \"you are a typo linter. for each typo in this diff, report filename:line on one line and the issue on the next. return nothing else.\""
  }
}
```

Run it with `npm run lint:claude`.

### Get structured output

Use `--output-format` to control how responses are returned:

* `text` (default): plain text output
* `json`: structured JSON with result, session ID, and metadata
* `stream-json`: newline-delimited JSON for real-time streaming

This example returns a project summary as JSON with session metadata, with the text result in the `result` field:

```bash theme={null}
claude -p "Summarize this project" --output-format json
```

To avoid treating an error as Claude's answer, check the `is_error` field before you use the `result` field. If an [API error](/docs/en/agent-sdk/agent-loop#handle-the-result) such as a failed sign-in or a rate limit ends the run, `is_error` is `true`. The `subtype` field is still `"success"`.

The `result` field can contain a short follow-up when [background work](#background-tasks-at-exit) starts another turn. In Claude Code v2.1.353 or later, look for Claude's earlier answer in the [`earlier_results`](#read-answers-when-background-work-starts-another-turn) array.

To get output conforming to a specific schema, use `--output-format json` with `--json-schema` and a [JSON Schema](https://json-schema.org/) definition. The response includes metadata about the request (session ID, usage, etc.) with the structured output in the `structured_output` field.

This example extracts function names and returns them as an array of strings:

```bash theme={null}
claude -p "Extract the main function names from auth.py" \
  --output-format json \
  --json-schema '{"type":"object","properties":{"functions":{"type":"array","items":{"type":"string"}}},"required":["functions"]}'
```

If the value isn't a valid JSON Schema, `claude` exits with `Error: --json-schema is not a valid JSON Schema` followed by the validator's diagnostic. Claude Code accepts schemas that use the `format` keyword, such as `"format": "email"`, but treats `format` as an annotation and doesn't enforce it.

If a run ends without valid structured output, for example because Claude declined the request, the response has no `structured_output` field. Before your script uses `structured_output`, check that the field is present.

> [!TIP]
>
> Use a tool like [jq](https://jqlang.org/) to parse the response and extract specific fields:
>
> ```bash theme={null}
> # Extract the text result
> claude -p "Summarize this project" --output-format json | jq -r '.result'
>
> # Extract structured output
> claude -p "Extract function names from auth.py" \
>   --output-format json \
>   --json-schema '{"type":"object","properties":{"functions":{"type":"array","items":{"type":"string"}}},"required":["functions"]}' \
>   | jq '.structured_output'
> ```

### Stream responses

Use `--output-format stream-json` with `--verbose` and `--include-partial-messages` to receive tokens as they're generated. Each line is a JSON object representing an event:

```bash theme={null}
claude -p "Explain recursion" --output-format stream-json --verbose --include-partial-messages
```

Find each [`result` message](/docs/en/agent-sdk/typescript#sdkresultmessage) by `type`, because a message such as a task notification can follow a result and start another turn. A successful `result` message holds any final response text, the running cost total, and session metadata.

If your program reads the stream slowly, Claude Code waits up to 30 seconds for queued output to drain before exiting.

The following example uses [jq](https://jqlang.org/) to filter for text deltas and display only the streaming text. The `-r` flag outputs raw strings (no quotes) and `-j` joins without newlines so tokens stream continuously:

```bash theme={null}
claude -p "Write a poem" --output-format stream-json --verbose --include-partial-messages | \
  jq -rj 'select(.type == "stream_event" and .event.delta.type? == "text_delta") | .event.delta.text'
```

For programmatic streaming with callbacks and message objects, see [Stream responses in real-time](/docs/en/agent-sdk/streaming-output) in the Agent SDK documentation.

#### Follow subagent messages

Messages from [subagents](/docs/en/sub-agents) and from skills that [run in a subagent](/docs/en/skills#run-skills-in-a-subagent) appear in the stream as `assistant` and `user` messages. Their `parent_tool_use_id` field says which run each one belongs to. Messages from the main conversation carry `null` in that field.

The first message from a forked skill, or from a [foreground](/docs/en/sub-agents#run-subagents-in-foreground-or-background) subagent other than a [fork](/docs/en/sub-agents#fork-the-current-conversation), is a `user` message with the subagent's prompt or the skill's content. After that first message, Claude Code emits:

* **By default**: the run's `tool_use` and `tool_result` blocks.
* **With [`--forward-subagent-text`](/docs/en/cli-reference#cli-flags) or [`CLAUDE_CODE_FORWARD_SUBAGENT_TEXT`](/docs/en/env-vars)**: the run's text and thinking blocks too, so you can reconstruct each run's transcript.

When you enable either option, Claude Code forwards messages from [subagents at every nesting depth](/docs/en/sub-agents#let-subagents-spawn-their-own-subagents), whether each one was spawned with the Agent tool or started as a forked skill. In `parent_tool_use_id`, the nested subagent's messages carry the ID of the Agent or Skill tool call that started it, so you can rebuild the full nesting tree by following those IDs.

A run that Claude starts with a tool call carries that tool call's ID. A forked skill that you start by passing `/<skill-name>` as the prompt has no tool call, so its messages carry a `forked-command-` value instead and arrive after it finishes.

The following table lists ways a run starts, with the `parent_tool_use_id` value and when messages arrive:

| How the run starts | `parent_tool_use_id` | When its messages arrive |
| :- | :- | :- |
| Claude calls the Agent tool from the main conversation | The ID of that Agent `tool_use` block | While the subagent works |
| Claude calls the Skill tool for a forked skill from the main conversation | The ID of that Skill `tool_use` block | While the forked skill works |
| You pass `/<skill-name>` as the prompt | A value that starts with `forked-command-` | Together and in order after the forked skill finishes |

For a forked skill started from the prompt, match `parent_tool_use_id` on the `forked-command-` prefix, because the name after it can differ from the one you typed.

If some of these messages are missing from your stream, check your Claude Code version against these minimums:

* **A forked skill that Claude starts with the Skill tool from the main conversation**: v2.1.86 or later for its `tool_use` and `tool_result` blocks, and v2.1.265 or later for its first `user` message and its text and thinking blocks
* **Messages of subagents that a forked skill spawns, and of forked skills started inside a subagent or another forked skill**: v2.1.275 or later
* **Messages of a forked skill you start by passing `/<skill-name>` as the prompt**: v2.1.287 or later

#### Handle API retries

When an API request fails with a retryable error, Claude Code emits a `system/api_retry` event before retrying. On v2.1.246 or later, when a `401` or `403` rejects an [`apiKeyHelper`](/docs/en/settings-reference#apikeyhelper) credential, Claude Code makes the first two retries quietly with no event, then emits the event as usual from the third consecutive retry onward. The quiet retries still count toward `attempt`. You can use the event to show retry progress in your own interface.

| Field | Type | Description |
| - | - | - |
| `type` | `"system"` | message type |
| `subtype` | `"api_retry"` | identifies this as a retry event |
| `attempt` | integer | current attempt number, starting at 1 |
| `max_retries` | integer | total retries permitted for this failure's cause |
| `retry_delay_ms` | integer | milliseconds until the next attempt |
| `error_status` | integer or null | HTTP status code of the failed attempt, or `null` when the attempt got no HTTP response from the API |
| `no_response` | object, optional | present only when the failed attempt got [no response headers in time](/docs/en/errors#no-response-from-api). `waited_ms` is how long that attempt waited and `retry_wait_ms` is how long the retry will wait. Requires Claude Code v2.1.261 or later |
| `usage_limit` | object, optional | present only while the retry waits for a [usage limit](/docs/en/errors#youve-hit-your-session-limit) to reset, with [`CLAUDE_CODE_RETRY_WATCHDOG`](/docs/en/errors#tune-retry-behavior) set. `resets_at` is the reset time in Unix seconds. The optional `rate_limit_type` names the limit, such as `seven_day`. Requires Claude Code v2.1.348 or later |
| `error` | string | error category: `authentication_failed`, `oauth_org_not_allowed`, `account_on_hold`, `billing_error`, `rate_limit`, `overloaded`, `invalid_request`, `model_not_found`, `server_error`, `max_output_tokens`, `cloud_credential_error`, or `unknown` |
| `uuid` | string | unique event identifier |
| `session_id` | string | session the event belongs to |

#### Read session metadata

The `system/init` event reports session metadata including the model, tools, MCP servers, and loaded plugins. It is the first event in the stream unless startup events precede it:

* `plugin_install` events, when [`CLAUDE_CODE_SYNC_PLUGIN_INSTALL`](/docs/en/env-vars) is set.
* [`hook_started`, `hook_progress`, and `hook_response` events](/docs/en/agent-sdk/typescript#sdkhookstartedmessage), while a configured [`SessionStart`](/docs/en/hooks#sessionstart) or [`Setup`](/docs/en/hooks#setup) hook runs. These stream as the hook produces them.

The event also carries an optional `capabilities` array of strings naming the protocol behaviors this Claude Code version implements, such as `interrupt_receipt_v1` or `interrupt_cancel_queued_v1`. Check it to feature-detect instead of comparing version strings, and ignore values you don't recognize. See [`SDKSystemMessage`](/docs/en/agent-sdk/typescript#sdksystemmessage) for the capability list.

#### Fail CI when a plugin or MCP server doesn't load

Use the plugin fields in the `system/init` event to catch a plugin that didn't load:

| Field | Type | Description |
| - | - | - |
| `plugins` | array | plugins that loaded successfully, each with `name` and `path` |
| `plugin_errors` | array | plugin load-time errors, each with `plugin`, `type`, and `message`. Includes unsatisfied dependency versions and `--plugin-dir` load failures such as a missing path or invalid archive. The key is omitted when there are no errors |

When a `--plugin-dir` directory or archive itself fails to load, its `plugin_errors` entry includes the resolved absolute path as `path`. Use it to tell which of several `--plugin-dir` values failed. The `path` field requires Claude Code v2.1.283 or later.

Use the MCP server fields the same way. When you pass [`--mcp-config`](/docs/en/cli-reference#cli-flags) with `-p`, Claude Code waits for still-pending servers before running the first turn, up to the [`MCP_TIMEOUT`](/docs/en/env-vars) startup timeout, 30 seconds by default. A remote server with a [cached tool list](/docs/en/agent-sdk/mcp#connection-timing) skips the wait and shows `pending` in `system/init`. In a [self-hosted environment](/docs/en/self-hosted-environments-configuration#connection-timing), a shorter wait applies instead. The wait requires Claude Code v2.1.221 or later.

Claude Code validates each `--mcp-config` entry at startup and skips entries that fail validation, for example a `url` entry with no `type`. The run continues and exits cleanly, so check these fields to catch a server that never loaded:

| Field | Type | Description |
| - | - | - |
| `mcp_servers` | array | MCP servers in the session, each with `name` and `status` |
| `mcp_server_errors` | array | `--mcp-config` entries skipped by config validation, each with `name`, `type`, and `message`. `type` is a skip category such as `unknown_type`, `url_missing_type`, `invalid_config`, or `reserved_name`; treat values you don't recognize as a generic skip. Affected servers are absent from `mcp_servers`. The key is omitted when there are no errors, so a CI gate can fail on a non-empty array |

When you run the command yourself in a terminal, Claude Code also prints a startup warning to stderr, such as `Warning: 1 MCP server skipped due to invalid config:`, followed by the reason for each skipped entry.

When you redirect stderr, or when a program such as a CI runner or an SDK host captures it, Claude Code prints no warning. It reports the skipped entries only in the `mcp_server_errors` field.

#### Track plugin installs

When [`CLAUDE_CODE_SYNC_PLUGIN_INSTALL`](/docs/en/env-vars) is set, Claude Code emits `system/plugin_install` events while marketplace plugins install before the first turn. Use these to surface install progress in your own UI.

| Field | Type | Description |
| - | - | - |
| `type` | `"system"` | message type |
| `subtype` | `"plugin_install"` | identifies this as a plugin install event |
| `status` | `"started"`, `"installed"`, `"failed"`, or `"completed"` | `started` and `completed` bracket the overall install; `installed` and `failed` report individual marketplaces |
| `name` | string, optional | marketplace name, present on `installed` and `failed` |
| `error` | string, optional | failure message, present on `failed` |
| `uuid` | string | unique event identifier |
| `session_id` | string | session the event belongs to |

### Auto-approve tools

To let Claude use tools without a permission prompt, list them with the `--allowedTools` flag. Here's what Claude can do when you list these tools:

* **`Read`, `Edit`, and `Write`**: read, edit, and create files without asking. Exceptions include writes to [protected paths](/docs/en/permission-modes#protected-paths) and reads from [network paths](/docs/en/permissions#network-paths).
* **`Bash`**: run most shell commands without asking. In [auto mode](/docs/en/permission-modes#how-auto-mode-evaluates-actions) and [plan mode](/docs/en/permission-modes#analyze-before-you-edit-with-plan-mode), a classifier model can review them first.

This example runs a test suite and fixes failures with those four tools listed:

```bash theme={null}
claude -p "Run the test suite and fix any failures" \
  --allowedTools "Bash,Read,Edit,Write"
```

Calls to tools you didn't list run if they don't need approval.

In a [Manual mode](/docs/en/permission-modes#available-modes) `claude -p` run, a call that needs approval is denied unless something approves it, such as a [`PermissionRequest` hook](/docs/en/hooks#permissionrequest) or a [`--permission-prompt-tool`](/docs/en/cli-reference#cli-flags). With Claude Code v2.1.302 or later, `claude -p` runs start in Manual mode when [nothing sets a permission mode](/docs/en/permission-modes#which-mode-a-non-interactive-run-starts-in).

#### Set a permission mode for a run

To set a baseline for the whole session instead of listing individual tools, pass a [permission mode](/docs/en/permission-modes) with `--permission-mode`, such as `auto`, `dontAsk`, or `acceptEdits`:

* **`auto`**: pass `--permission-mode auto` to have a classifier review most actions instead of you
* **`dontAsk`**: Claude Code denies every call that would otherwise prompt, which is useful for locked-down CI runs, though a [mod](/docs/en/plugins/mods/overview) you installed can still approve some of those calls. To check which calls a mod can approve, see [Extend permissions with hooks](/docs/en/permissions#precedence-among-rules-hooks-and-mods).

  Most calls that your `--allowedTools` entries cover still run. See [which calls are denied anyway](/docs/en/permission-modes#allow-only-pre-approved-tools-with-dontask-mode)
* **`acceptEdits`**: Claude writes files without a permission prompt, and Claude Code auto-approves common filesystem commands such as `mkdir`, `touch`, `mv`, and `cp`. The [actions no mode auto-approves](/docs/en/permission-modes#actions-no-mode-auto-approves) still apply. Apart from the [read-only command set](/docs/en/permissions#read-only-commands), other shell commands and network requests still need an `--allowedTools` entry or a `permissions.allow` rule. See [what `acceptEdits` auto-approves](/docs/en/permission-modes#auto-approve-file-edits-with-acceptedits-mode)

This example applies lint fixes with `acceptEdits` as the baseline:

```bash theme={null}
claude -p "Apply the lint fixes" --permission-mode acceptEdits
```

### Turn off permission prompts in unattended runs

Pass `--permission-prompts none` when nobody is available to answer permission prompts, for example in a scheduled job. The flag matters most when your run has a permission host: an Agent SDK app with a [`canUseTool` callback](/docs/en/agent-sdk/user-input), or an MCP tool you pass with [`--permission-prompt-tool`](/docs/en/cli-reference#cli-flags). Without the flag or the [`permissions.denyInsteadOfPrompting`](/docs/en/settings-reference#permissions-denyinsteadofprompting) setting, your run waits for that host to answer each permission request.

This example runs an unattended task in [auto mode](/docs/en/permission-modes#eliminate-prompts-with-auto-mode):

```bash theme={null}
claude -p "Update the dependency pins and run the tests" --permission-mode auto --permission-prompts none
```

With `--permission-prompts none`, Claude Code settles these cases without asking the host:

* **Permission prompts**: your permission rules and permission mode apply first. A call that still needs approval is denied unless a [`PermissionRequest` hook](/docs/en/hooks#permissionrequest) allows it.
* **Tools that need an answer**: Claude Code removes tools such as [`AskUserQuestion`](/docs/en/tools-reference#askuserquestion-tool-behavior)
* **[MCP elicitation requests](/docs/en/mcp#respond-to-mcp-elicitation-requests)**: the request is cancelled unless an [`Elicitation` hook](/docs/en/hooks#elicitation) answers it

With `--output-format stream-json`, denials appear as `permission_denied` system messages, and the final result message lists them in `permission_denials`.

> [!NOTE]
>
> The `--permission-prompts none` flag lasts for one run. To deny calls that would wait on a permission prompt in later runs too, set [`permissions.denyInsteadOfPrompting`](/docs/en/settings-reference#permissions-denyinsteadofprompting) to `true` in your user or managed settings.

### Create a commit

This example commits your staged changes with only a `git commit` rule in the `--allowedTools` flag, because Claude can run the [read-only command](/docs/en/permissions#read-only-commands) `git diff --staged` without one:

```bash theme={null}
claude -p "Look at my staged changes and create an appropriate commit" \
  --allowedTools "Bash(git commit *)"
```

The `--allowedTools` flag uses [permission rule syntax](/docs/en/settings-reference#permission-rule-syntax). With the trailing ` *`, `Bash(git commit *)` matches `git commit` with or without arguments. The space before `*` is important: without it, `Bash(git commit*)` would also match `git commit-tree`.

> [!NOTE]
>
> Command support differs in `-p` mode:
>
> * User-invoked [skills](/docs/en/skills) and custom commands work. To run one, start the prompt with `/skill-name`.
> * [Skills from MCP servers](/docs/en/mcp#requirements-for-skills-from-mcp-servers) aren't supported.
> * Built-in commands that only run in the terminal interface, such as `/login`, aren't available.
> * `/model`, `/effort`, `/fast`, `/color`, and `/rename` accept the value as an argument, for example `/model sonnet`, and `/mcp` with no argument prints a text summary of server status. These forms follow each command's [availability notes](/docs/en/commands#all-commands).
> * To change a setting, pass `key=value` to `/config`, for example `/config verbose=true`.
> * `/output-style <style>` switches [output styles](/docs/en/output-styles) and `/output-style` alone lists them. Requires Claude Code v2.1.269 or later.

### Customize the system prompt

Use `--append-system-prompt` to add instructions while keeping Claude Code's default behavior. This example pipes a PR diff to Claude and instructs it to review for security vulnerabilities. Save it as a shell script, for example `review.sh`:

```bash theme={null}
gh pr diff "$1" | claude -p \
  --append-system-prompt "You are a security engineer. Review for vulnerabilities." \
  --output-format json
```

In the script, `"$1"` stands for the first argument you pass on the command line. Run `bash review.sh 123` and the shell replaces `"$1"` with `123`, so the script fetches the diff for PR 123. Claude Code prints the review as JSON, with the text in the `result` field.

See [system prompt flags](/docs/en/cli-reference#system-prompt-flags) for more options including `--system-prompt` to fully replace the default prompt. If you replace it, the run also starts without the [git status snapshot](/docs/en/settings-reference#includegitinstructions).

### Continue conversations

Use `--continue` to continue the most recent conversation, or `--resume` with a session ID to continue a specific conversation. On Claude Code v2.1.257 or later, when you pass `--continue`, Claude Code opens a [background session](/docs/en/sessions#where-the-session-picker-looks) that has finished, but not one that is still running. This example runs a review, then sends follow-up prompts:

```bash theme={null}
# First request
claude -p "Review this codebase for performance issues"

# Continue the most recent conversation
claude -p "Now focus on the database queries" --continue
claude -p "Generate a summary of all issues found" --continue
```

If you're running multiple conversations, capture the session ID to resume a specific one:

```bash theme={null}
session_id=$(claude -p "Start a review" --output-format json | jq -r '.session_id')
claude -p "Continue that review" --resume "$session_id"
```

You can run the two commands from different directories: Claude Code [finds the session by its ID](/docs/en/sessions#resume-by-session-id-or-name) in any project on this machine.

In place of the session ID, you can pass `--resume` the absolute path to a session's `.jsonl` [transcript file](/docs/en/sessions#where-transcripts-are-stored), and Claude Code continues the conversation stored in that file.

### Change when a session compacts

If you haven't set an auto-compact window, `claude -p` and Agent SDK sessions use `auto`, a size that Anthropic tunes per model. For the size on current models, see [Compaction near 400K on a 1M model](/docs/en/model-config#compaction-near-400k-on-a-1m-model). To opt out of `auto`, [set the auto-compact window](/docs/en/model-config#set-the-auto-compact-window) in your settings.

## Next steps

* [Agent SDK quickstart](/docs/en/agent-sdk/quickstart): build your first agent with Python or TypeScript
* [CLI reference](/docs/en/cli-reference): all CLI flags and options
* [GitHub Actions](/docs/en/github-actions): use the Agent SDK in GitHub workflows
* [GitLab CI/CD](/docs/en/gitlab-ci-cd): use the Agent SDK in GitLab pipelines