# Automate actions with hooks
Source: https://code.claude.com/docs/en/hooks-guide

Run shell commands automatically when Claude Code edits files, finishes tasks, or needs input. Format code, send notifications, validate commands, and enforce project rules.

Hooks are user-defined shell commands. Claude Code runs them at specific points in its lifecycle, which gives you deterministic control: certain actions always happen rather than relying on the LLM to choose to run them. Use hooks to enforce project rules, automate repetitive tasks, and integrate Claude Code with your existing tools.

For decisions that require judgment rather than deterministic rules, you can also use [prompt-based hooks](#prompt-based-hooks) or [agent-based hooks](#agent-based-hooks) that use a Claude model to evaluate conditions.

For other ways to extend Claude Code, see [skills](/docs/en/skills) for giving Claude additional instructions and executable commands, [subagents](/docs/en/sub-agents) for running tasks in isolated contexts, and [plugins](/docs/en/plugins/overview) for packaging extensions to share across projects.

> [!TIP]
>
> This guide covers common use cases and how to get started. For full event schemas, JSON input/output formats, and advanced features like async hooks and MCP tool hooks, see the [Hooks reference](/docs/en/hooks).

## Set up your first hook

To create a hook, add a `hooks` block to a [settings file](#configure-hook-location). This walkthrough creates a desktop notification hook, so you get alerted whenever Claude is waiting for your input instead of watching the terminal.

**1. Add the hook to your settings**

Open `~/.claude/settings.json` and add a `Notification` hook. If the file doesn't exist, create it. The example below uses `osascript` for macOS; see [Get notified when Claude needs input](#get-notified-when-claude-needs-input) for Linux and Windows commands.

```json theme={null}
{
  "hooks": {
    "Notification": [
      {
        "matcher": "",
        "hooks": [
          {
            "type": "command",
            "command": "osascript -e 'display notification \"Claude Code needs your attention\" with title \"Claude Code\"'"
          }
        ]
      }
    ]
  }
}
```

If your settings file already has a `hooks` key, add `Notification` as a sibling of the existing event keys rather than replacing the whole object. Each event name is a key inside the single `hooks` object:

```json theme={null}
{
  "hooks": {
    "PostToolUse": [
      {
        "matcher": "Edit|Write",
        "hooks": [{ "type": "command", "command": "f=$(jq -r '.tool_input.file_path') && npx prettier --write --ignore-unknown \"$f\"" }]
      }
    ],
    "Notification": [
      {
        "matcher": "",
        "hooks": [{ "type": "command", "command": "osascript -e 'display notification \"Claude Code needs your attention\" with title \"Claude Code\"'" }]
      }
    ]
  }
}
```

You can also ask Claude to write the hook for you by describing what you want in the CLI.

**2. Verify the configuration**

Type `/hooks` at the Claude Code prompt to open the hooks browser. Your new hook appears in the list under `Notification`.

**3. Test the hook**

Press `Esc` to return to the CLI. Press `Shift+Tab` until the status bar shows `⏸ manual mode on`, ask Claude to do something that requires permission, then switch away from the terminal. You should receive a desktop notification.

## What you can automate

Hooks let you run code at key points in Claude Code's lifecycle: format files after edits, block commands before they execute, send notifications when Claude needs input, inject context at session start, and more. For the full list of hook events, see the [Hooks reference](/docs/en/hooks#hook-lifecycle).

Each example includes a ready-to-use configuration block that you add to a [settings file](#configure-hook-location).

For a production example of hooks that run a separate model review and feed findings back into the session, see [how the `security-guidance` plugin integrates with Claude Code](/docs/en/security-guidance#how-the-plugin-integrates-with-claude-code).

### Get notified when Claude needs input

Get a desktop notification whenever Claude finishes working and needs your input, so you can switch to other tasks without checking the terminal.

This hook uses the `Notification` event, which Claude Code fires when Claude is waiting for input or permission. See [when each notification type fires](/docs/en/hooks#notification) for the exact timing.

Each tab below uses the platform's native notification command. Add this to `~/.claude/settings.json`:

> [tab] macOS
>
> ```json theme={null}
> {
>   "hooks": {
>     "Notification": [
>       {
>         "matcher": "",
>         "hooks": [
>           {
>             "type": "command",
>             "command": "osascript -e 'display notification \"Claude Code needs your attention\" with title \"Claude Code\"'"
>           }
>         ]
>       }
>     ]
>   }
> }
> ```
>
> > [accordion] If no notification appears
> >
> > `osascript` routes notifications through the built-in Script Editor app. If Script Editor doesn't have notification permission, the command fails silently, and macOS won't prompt you to grant it.
> >
> > Run this in Terminal once to make Script Editor appear in your notification settings:
> >
> > ```bash theme={null}
> > osascript -e 'display notification "test"'
> > ```
> >
> > Nothing will appear yet. Open **System Settings > Notifications**, find **Script Editor** in the list, and turn on **Allow Notifications**. Run the command again to confirm the test notification appears.

> [tab] Linux
>
> ```json theme={null}
> {
>   "hooks": {
>     "Notification": [
>       {
>         "matcher": "",
>         "hooks": [
>           {
>             "type": "command",
>             "command": "notify-send 'Claude Code' 'Claude Code needs your attention'"
>           }
>         ]
>       }
>     ]
>   }
> }
> ```
>
> > [accordion] If no notification appears
> >
> > `notify-send` needs a desktop notification daemon, which headless servers, SSH sessions, and most containers don't have. Test the command directly first:
> >
> > ```bash theme={null}
> > notify-send 'Claude Code' 'test'
> > ```
> >
> > If the command isn't found, install the `libnotify-bin` package on Debian and Ubuntu, or your distribution's equivalent.

> [tab] Windows (PowerShell)
>
> ```json theme={null}
> {
>   "hooks": {
>     "Notification": [
>       {
>         "matcher": "",
>         "hooks": [
>           {
>             "type": "command",
>             "command": "powershell.exe -Command \"[System.Reflection.Assembly]::LoadWithPartialName('System.Windows.Forms'); [System.Windows.Forms.MessageBox]::Show('Claude Code needs your attention', 'Claude Code')\""
>           }
>         ]
>       }
>     ]
>   }
> }
> ```
>
> > [accordion] If no dialog appears
> >
> > This command opens a dialog box rather than a notification in the corner of your screen, so the dialog can open behind your terminal window. Test the command directly in PowerShell first.
> >
> > If you run Claude Code inside WSL, `powershell.exe` must be available on your `PATH` through Windows interop.

The empty `matcher` fires on all notification types. To fire only on specific events, set it to a notification type, such as one of these:

| Matcher | Fires when |
| :- | :- |
| `permission_prompt` | Claude needs you to approve a tool use or a sandboxed command's [network request](/docs/en/sandbox-setup#network-isolation), and the prompt has waited about six seconds |
| `idle_prompt` | In a terminal or [background session](/docs/en/agent-view), Claude finished responding about 60 seconds ago and you haven't typed since |
| `auth_success` | Authentication completes |
| `auth_storage_failure` | Your claude.ai sign-in from a terminal session completes, but Claude Code can't save the new credentials to its [credential storage](/docs/en/authentication#credential-management). Fires in place of `auth_success` |
| `elicitation_dialog` | An MCP server opens an elicitation form and you haven't typed for about six seconds |
| `elicitation_url_dialog` | An MCP server asks you to open a browser URL and you haven't typed for about six seconds |
| `elicitation_complete` | An MCP server reports that a [URL-mode elicitation](/docs/en/hooks#elicitation-input) is complete |
| `elicitation_response` | An MCP elicitation response is sent back to the server |
| `agent_needs_input` | A background session starts waiting on your input while [agent view](/docs/en/agent-view) is open. Also fires when a terminal session shows you an [agent team teammate's terminal setup question](/docs/en/agent-teams#choose-a-display-mode) or auto mode's notice about [classifier request charges](/docs/en/auto-mode-classifier-billing) and you haven't typed for about six seconds |
| `agent_completed` | A background session finishes or fails. Fires only while [agent view](/docs/en/agent-view) is open |
| `quota_auto_resume_fired` | Claude Code continues your task after a claude.ai usage limit paused it: at the reset, or sooner when something you do in Claude Code during the wait, such as adding usage credits, upgrading your plan, or switching models, makes usage available again, with the [model-setting exception](/docs/en/interactive-mode#wait-for-a-usage-limit-to-reset) |
| `quota_auto_resume_stale` | A claude.ai usage limit reset while your computer slept for more than about 30 minutes. Claude Code waits for you to press `Enter` instead of continuing. After a shorter sleep it continues and fires `quota_auto_resume_fired` instead |
| `quota_auto_resume_disabled` | Claude Code ends its wait for a claude.ai usage limit without continuing your task: [`autoContinueAtUsageLimit`](/docs/en/settings-reference#autocontinueatusagelimit) turned off or the reset moved more than 24 hours away during a wait Claude Code started on its own, the continued task kept hitting the limit, or the continuation was blocked before it reached the model. Doesn't fire when you press `Esc` or `Ctrl+C`, or pick **Don't continue automatically** |
| `plugin_notification` | A [mod](/docs/en/plugins/mods/api#show-something-without-starting-a-turn) raises a notification with `$.ui.notify`. The hook's `title` is the mod's name unless the mod set one |

Claude Code times `permission_prompt` differently in a terminal and in Claude Desktop, the VS Code extension, and other hosts that answer permission requests through the Agent SDK. See [when each notification type fires](/docs/en/hooks#notification) for both timings.

The `quota_auto_resume_fired`, `quota_auto_resume_stale`, and `quota_auto_resume_disabled` matchers require Claude Code v2.1.234 or later. The `auth_storage_failure` matcher requires v2.1.288 or later.

In terminal sessions, `permission_prompt` for a sandboxed command's network request requires Claude Code v2.1.246 or later.

`agent_needs_input` for a teammate's terminal setup question requires Claude Code v2.1.248 or later.

Type `/hooks` at the Claude Code prompt and confirm the hook appears under `Notification`.

### Auto-format code after edits

Automatically run [Prettier](https://prettier.io/) on every file Claude edits, so formatting stays consistent without manual intervention.

This hook uses the `PostToolUse` event with an `Edit|Write` matcher, so it runs only after file-editing tools. The command extracts the edited file path with [`jq`](https://jqlang.org/) and passes it to Prettier. Add this to `.claude/settings.json` in your project root:

```json theme={null}
{
  "hooks": {
    "PostToolUse": [
      {
        "matcher": "Edit|Write",
        "hooks": [
          {
            "type": "command",
            "command": "f=$(jq -r '.tool_input.file_path') && npx prettier --write --ignore-unknown \"$f\""
          }
        ]
      }
    ]
  }
}
```

To test the hook, ask Claude to add a line with single-quoted strings to a JavaScript file, then open the file: with Prettier's default settings, the hook rewrites them to double quotes.

When the hook succeeds, Claude Code shows nothing in the conversation. To confirm the hook ran, check that the edited file is reformatted, or see [Check what a hook did](#check-what-a-hook-did).

To reformat a specific file however it changes, including when a `Bash` command rewrites it, use a [FileChanged](/docs/en/hooks#filechanged) hook instead.

> [!NOTE]
>
> The Bash examples on this page use `jq` for JSON parsing. Install it with `brew install jq` on macOS, `apt-get install jq` on Debian and Ubuntu, or see [`jq` downloads](https://jqlang.org/download/).

### Block edits to protected files

Stop Claude's `Edit` and `Write` tools from modifying sensitive files like `.env`, `package-lock.json`, or anything in `.git/`. Claude receives feedback explaining why the edit was blocked, so it can adjust its approach.

This example uses a separate script file that the hook calls. The script checks the target file path against a list of protected patterns and exits with code 2 to block the edit.

**1. Create the hook script**

Save this to `.claude/hooks/protect-files.sh`:

```bash theme={null}
#!/bin/bash
# protect-files.sh

INPUT=$(cat)

# Exit 2 if jq can't read the input.
# A missing file_path becomes an empty string, so the script doesn't block the call.
FILE_PATH=$(echo "$INPUT" | jq -er '.tool_input.file_path // ""') || { echo "Blocked: can't read hook input" >&2; exit 2; }

# Normalize Windows backslash separators so the patterns below match
FILE_PATH="${FILE_PATH//\\//}"

PROTECTED_PATTERNS=(".env" "package-lock.json" ".git/")

for pattern in "${PROTECTED_PATTERNS[@]}"; do
  if [[ "$FILE_PATH" == *"$pattern"* ]]; then
    echo "Blocked: $FILE_PATH matches protected pattern '$pattern'" >&2
    exit 2
  fi
done

exit 0
```

**2. Make the script executable on macOS and Linux**

Hook scripts must be executable for Claude Code to run them:

```bash theme={null}
chmod +x .claude/hooks/protect-files.sh
```

**3. Register the hook**

Add a `PreToolUse` hook to `.claude/settings.json` that runs the script before any `Edit` or `Write` tool call:

```json theme={null}
{
  "hooks": {
    "PreToolUse": [
      {
        "matcher": "Edit|Write",
        "hooks": [
          {
            "type": "command",
            "command": "\"$CLAUDE_PROJECT_DIR\"/.claude/hooks/protect-files.sh"
          }
        ]
      }
    ]
  }
}
```

**4. Test the hook**

Ask Claude to add a comment to your `.env` file. Claude Code blocks the edit before it runs and passes the script's `matches protected pattern` message to Claude as feedback.

Claude can still change the protected files with shell commands. To block some of those commands, add an [`Edit` deny rule](/docs/en/permissions#what-read-and-edit-rules-cover) per path under `permissions.deny` in `.claude/settings.json`, like `Edit(/.env)` for the project root's `.env`.

Even with those rules, Claude can change `.env` in other ways. To limit which files commands can write to, [configure the sandbox](/docs/en/sandbox-setup#configure-sandboxing).

### Re-inject context after compaction

When Claude's context window fills up, compaction summarizes the conversation to free space. This can lose important details. Use a `SessionStart` hook with a `compact` matcher to re-inject critical context after every compaction.

Claude Code adds plain text your command writes to stdout to Claude's context. This example reminds Claude of project conventions and recent work. Add this to `.claude/settings.json` in your project root:

```json theme={null}
{
  "hooks": {
    "SessionStart": [
      {
        "matcher": "compact",
        "hooks": [
          {
            "type": "command",
            "command": "echo 'Reminder: use Bun, not npm. Run bun test before committing. Current sprint: auth refactor.'"
          }
        ]
      }
    ]
  }
}
```

You can replace the `echo` with any command that produces dynamic output, like `git log --oneline -5` to show recent commits. For injecting context on every session start, consider using [CLAUDE.md](/docs/en/memory) instead. For environment variables, see [`CLAUDE_ENV_FILE`](/docs/en/hooks#persist-environment-variables) in the reference.

### Audit configuration changes

To track when settings or skills files change during a session, use a [`ConfigChange` hook](/docs/en/hooks#configchange).

This example appends each `ConfigChange` event to an audit log. Add this to `~/.claude/settings.json`:

```json theme={null}
{
  "hooks": {
    "ConfigChange": [
      {
        "matcher": "",
        "hooks": [
          {
            "type": "command",
            "command": "jq -c '{timestamp: now | todate, source: .source, file: .file_path}' >> ~/claude-config-audit.log"
          }
        ]
      }
    ]
  }
}
```

The matcher filters by configuration type: `user_settings`, `project_settings`, `local_settings`, `policy_settings`, or `skills`. For the input schema and the changes that skip the hook, see the [ConfigChange reference](/docs/en/hooks#configchange).

To confirm the hook records changes, edit a settings file in another editor while a session is running, then open `~/claude-config-audit.log`. The hook appends a JSON line with the timestamp, source, and file path.

### Reload environment when directory or files change

Some projects set different environment variables depending on which directory you are in. Tools like [direnv](https://direnv.net/) do this automatically in your shell, but Claude's Bash tool doesn't pick up those changes on its own.

Pairing a `SessionStart` hook with a `CwdChanged` hook fixes this. `SessionStart` loads the variables for the directory you launch in, and `CwdChanged` reloads them each time Claude changes directory. Both write to `CLAUDE_ENV_FILE`, which Claude Code runs as a script preamble before each Bash command. Add this to `~/.claude/settings.json`:

```json theme={null}
{
  "hooks": {
    "SessionStart": [
      {
        "matcher": "startup|resume|clear|fork",
        "hooks": [
          {
            "type": "command",
            "command": "direnv export bash > \"$CLAUDE_ENV_FILE\""
          }
        ]
      }
    ],
    "CwdChanged": [
      {
        "hooks": [
          {
            "type": "command",
            "command": "direnv export bash > \"$CLAUDE_ENV_FILE\""
          }
        ]
      }
    ]
  }
}
```

Run `direnv allow` once in each directory that has an `.envrc` so direnv is permitted to load it. If you use devbox or nix instead of direnv, the same pattern works with `devbox shellenv` or `devbox global shellenv` in place of `direnv export bash`.

To react to specific files instead of every directory change, use `FileChanged` with a `matcher` listing the filenames to watch, separated by `|`. When building the watch list, Claude Code splits this value into literal filenames rather than evaluating it as a regex. See [FileChanged](/docs/en/hooks#filechanged) for how the same value also filters which hook groups run when a file changes. This example watches `.envrc` and `.env` in the working directory:

```json theme={null}
{
  "hooks": {
    "FileChanged": [
      {
        "matcher": ".envrc|.env",
        "hooks": [
          {
            "type": "command",
            "command": "direnv export bash > \"$CLAUDE_ENV_FILE\""
          }
        ]
      }
    ]
  }
}
```

See the [CwdChanged](/docs/en/hooks#cwdchanged) and [FileChanged](/docs/en/hooks#filechanged) reference entries for input schemas, `watchPaths` output, and `CLAUDE_ENV_FILE` details.

### Auto-approve specific permission prompts

Skip the approval dialog for tool calls you always allow. This example auto-approves `ExitPlanMode`, the tool Claude calls when it finishes presenting a plan and asks to proceed, so you aren't prompted every time a plan is ready.

Unlike the exit-code examples above, auto-approval requires your hook to write a JSON decision to stdout. Claude Code runs `PermissionRequest` hooks when it's about to ask you for permission, and if your hook returns `"behavior": "allow"`, Claude Code answers the request on your behalf. For a tool that [requires user interaction](/docs/en/hooks#allow-with-updatedinput), such as `ExitPlanMode`, the allow also needs `updatedInput`, or Claude Code ignores it and still shows the prompt.

The matcher scopes the hook to `ExitPlanMode` only, so no other prompts are affected. Add this to `~/.claude/settings.json`:

```json theme={null}
{
  "hooks": {
    "PermissionRequest": [
      {
        "matcher": "ExitPlanMode",
        "hooks": [
          {
            "type": "command",
            "command": "jq -c '{hookSpecificOutput: {hookEventName: \"PermissionRequest\", decision: {behavior: \"allow\", updatedInput: .tool_input}}}'"
          }
        ]
      }
    ]
  }
}
```

When the hook approves, Claude Code exits plan mode and restores whatever permission mode was active before you entered plan mode. The transcript shows "Allowed by PermissionRequest hook" where the dialog would have appeared. The hook path always keeps the current conversation: it can't clear context and start a fresh implementation session the way the dialog can.

To set a specific permission mode instead, return a [`setMode` entry](/docs/en/hooks#when-a-setmode-entry-is-ignored) in the `updatedPermissions` array of your hook's output. Set `destination: "session"` on the entry to apply the mode without saving it to a settings file.

> [!NOTE]
>
> `bypassPermissions` only applies if you started the session with bypass mode already available: `--dangerously-skip-permissions`, `--permission-mode bypassPermissions`, `--allow-dangerously-skip-permissions`, or `permissions.defaultMode: "bypassPermissions"` in [user, `--settings`, or managed settings](/docs/en/settings-reference#permissions-defaultmode). It doesn't apply if bypass mode is disabled by [`permissions.disableBypassPermissionsMode`](/docs/en/permissions#managed-settings), or if you started the session in [restricted mode](/docs/en/cli-reference#cli-flags).
>
> Claude Code never saves it as `defaultMode`.

To switch a terminal session to `acceptEdits`, replace the `command` line in that hook with this one:

```json theme={null}
"command": "jq -c '{hookSpecificOutput: {hookEventName: \"PermissionRequest\", decision: {behavior: \"allow\", updatedInput: .tool_input, updatedPermissions: [{type: \"setMode\", mode: \"acceptEdits\", destination: \"session\"}]}}}'"
```

Keep the matcher as narrow as possible. Matching on `.*` or leaving the matcher empty would auto-approve every tool permission prompt, including file writes and shell commands. See the [PermissionRequest reference](/docs/en/hooks#permissionrequest-decision-control) for the full set of decision fields.

## How hooks work

Claude Code fires hook events at specific points in its lifecycle. When an event fires, Claude Code runs the matching hooks in parallel; see [Hook handler fields](/docs/en/hooks#hook-handler-fields) for how duplicate handlers are treated. The table below shows each event and when it triggers:

| Event | When it fires |
| :- | :- |
| `SessionStart` | When a session begins or resumes |
| `Setup` | When you start Claude Code with `--init-only`, or with `--init` or `--maintenance` in `-p` mode. For one-time preparation in CI or scripts |
| `UserPromptSubmit` | When a prompt is submitted, before Claude processes it. Also fires on [turns Claude Code starts on its own](/docs/en/hooks#userpromptsubmit) |
| `UserPromptExpansion` | When a user-typed command expands into a prompt, before it reaches Claude. Can block the expansion |
| `PreSkillShellCommand` | Before a skill's [injected shell command](/docs/en/skills#inject-dynamic-context) runs. Can block the command |
| `PreToolUse` | Before a tool call executes. Can block it |
| `PermissionRequest` | When a tool call needs a permission decision |
| `PermissionDenied` | When auto mode denies a tool call, including denials without a classifier verdict. Use JSON `hookSpecificOutput.retry: true` to tell the model it may retry the denied tool call. Claude Code ignores `retry` when the classifier produced no verdict |
| `PostToolUse` | After a tool call succeeds |
| `PostToolUseFailure` | After a tool call fails |
| `PostToolBatch` | After a full batch of parallel tool calls resolves, before the next model call |
| `Notification` | When Claude Code sends a notification |
| `MessageDisplay` | While assistant message text is displayed |
| `SubagentStart` | When a subagent is spawned |
| `SubagentStop` | When a subagent finishes |
| `TaskCreated` | When a task is being created via `TaskCreate` |
| `TaskCompleted` | When a task is being marked as completed |
| `Stop` | When Claude finishes responding |
| `StopFailure` | When the turn ends due to an API error |
| `Interrupt` | When an interrupt ends the main conversation's turn |
| `TeammateIdle` | When an [agent team](/docs/en/agent-teams) teammate is about to go idle |
| `InstructionsLoaded` | When a CLAUDE.md or `.claude/rules/*.md` file is loaded into context. Fires at session start and when files are lazily loaded during a session |
| `ConfigChange` | When a configuration file changes during a session |
| `CwdChanged` | When the working directory changes, for example when Claude executes a `cd` command. Useful for reactive environment management with tools like direnv |
| `DirectoryAdded` | When a working directory is added mid-session via `/add-dir` or the SDK `register_repo_root` control request |
| `FileChanged` | When a watched file changes on disk. The `matcher` field specifies which filenames to watch |
| `WorktreeCreate` | When a worktree is being created via `--worktree`, `isolation: "worktree"`, or for a background session. Replaces default git behavior |
| `WorktreeRemove` | When a worktree that a `WorktreeCreate` hook created is being removed |
| `PreCompact` | Before context compaction |
| `PostCompact` | After context compaction completes |
| `PreModelSwitch` | Before Claude Code applies a model switch that you or a client requested. Can block the switch |
| `PostModelSwitch` | After the session's model changes, including changes Claude Code makes on its own, such as restoring the model when you resume a session |
| `Elicitation` | When an MCP server requests user input during a tool call |
| `ElicitationResult` | After a user responds to an MCP elicitation, before the response is sent back to the server |
| `SessionEnd` | When a session terminates |

Each hook has a `type` that determines how it runs. Most hooks use `"type": "command"`, which runs a shell command. Four other types are available:

* `"type": "http"`: POST event data to a URL. See [HTTP hooks](#http-hooks).
* `"type": "mcp_tool"`: call a tool on a configured MCP server. See [MCP tool hooks](/docs/en/hooks#mcp-tool-hook-fields).
* `"type": "prompt"`: single-turn LLM evaluation. See [Prompt-based hooks](#prompt-based-hooks).
* `"type": "agent"`: multi-turn verification with tool access. Agent hooks are experimental and may change. See [Agent-based hooks](#agent-based-hooks).

### Combine results from multiple hooks

When multiple `PreToolUse` hooks return a permission decision for the same tool call, the most restrictive decision applies, in the order `deny`, `defer`, `ask`, `allow`.

Don't rely on one hook's `deny` to suppress side effects in another hook.

The example below registers two `PreToolUse` hooks on `Bash`. The first appends every command to a log file and exits 0. The second runs a script that exits 2 to deny when the command contains `rm -rf`:

```json theme={null}
{
  "hooks": {
    "PreToolUse": [
      {
        "matcher": "Bash",
        "hooks": [
          {
            "type": "command",
            "command": "jq -r .tool_input.command >> ~/.claude/bash.log"
          },
          {
            "type": "command",
            "command": "\"$CLAUDE_PROJECT_DIR\"/.claude/hooks/block-rm-rf.sh"
          }
        ]
      }
    ]
  }
}
```

When Claude tries to run `rm -rf /tmp/build`, both hooks execute in parallel. The logging hook writes the command to `~/.claude/bash.log` and exits 0, which reports no decision. The guardrail hook exits 2, which denies the tool call. The deny takes precedence, so Claude Code blocks the command and shows Claude the guardrail's stderr. The log entry is still written because the logging hook already ran.

### Read input and return output

Hooks communicate with Claude Code through stdin, stdout, stderr, and exit codes. When an event fires, Claude Code passes event-specific data as JSON to your script's stdin. Your script reads that data, does its work, and tells Claude Code what to do next via the exit code.

#### Hook input

Every event includes common fields like `session_id`, a unique ID for the session, and `cwd`, the working directory when the event fired, but each event type adds different data. When Claude runs a Bash command, a `PreToolUse` hook receives these fields on stdin:

* `hook_event_name`: the event that triggered the hook
* `tool_name`: the tool Claude is about to use
* `tool_input`: the arguments Claude passed to the tool. For Bash, its `command` field holds the shell command.

For example, the hook input for an `npm test` command looks like this:

```json theme={null}
{
  "session_id": "abc123",
  "cwd": "/Users/sarah/myproject",
  "hook_event_name": "PreToolUse",
  "tool_name": "Bash",
  "tool_input": {
    "command": "npm test"
  }
}
```

Your script can parse that JSON and act on any of those fields. `UserPromptSubmit` hooks get the `prompt` text instead, `SessionStart` hooks get a `source` of `startup`, `resume`, `clear`, `compact`, or `fork`, and so on. See [Common input fields](/docs/en/hooks#common-input-fields) in the reference for shared fields, and each event's section for event-specific schemas.

#### Hook output

Your hook script tells Claude Code what to do next by writing to stdout or stderr and exiting with a specific code.

The following `PreToolUse` hook blocks a command:

```bash theme={null}
#!/bin/bash
INPUT=$(cat)

# Exit 2 if jq can't read the input.
# A missing command becomes an empty string, so the script makes no decision.
COMMAND=$(echo "$INPUT" | jq -er '.tool_input.command // ""') || { echo "Blocked: can't read hook input" >&2; exit 2; }

if echo "$COMMAND" | grep -qi "drop table"; then
  echo "Blocked: dropping tables is not allowed" >&2  # stderr becomes Claude's feedback
  exit 2                                               # exit 2 = block the action
fi

exit 0  # exit 0 = no decision; the normal permission flow applies
```

With an exit code besides 0 and 2 and no valid JSON output, the action proceeds on most events, unless the hook is one [whose failure blocks the action](/docs/en/hooks#block-the-action-when-a-hook-fails). A hook with `onFailure` set to `"block"` is one example. Exit 0 to report no objection, or exit 2 to block the action:

* **Exit 0**: if you exit 0 from a `PreToolUse` hook, the tool call still goes through the normal [permission flow](/docs/en/permissions), because exit 0 doesn't approve it. For `UserPromptSubmit`, `UserPromptExpansion`, `SessionStart`, and `PostModelSwitch` hooks, Claude Code adds stdout it [treats as plain text](/docs/en/hooks#exit-code-0) to Claude's context.
* **Exit 2**: write a reason to stderr. Depending on the event, Claude receives it as feedback so it can adjust, the user sees it, or no message appears, as with `ConfigChange` and `Elicitation`. Some events can't be blocked: for `SessionStart` and others, exit 2 shows stderr to the user and execution continues. See [exit code 2 behavior per event](/docs/en/hooks#exit-code-2-behavior-per-event) for the full list.

To look up the outcome for a combination of exit code and stdout on an event such as `PreToolUse`, see [Exit code output](/docs/en/hooks#exit-code-output). Check the same section for events with their own exit code rules, such as `WorktreeCreate`.

#### Structured JSON output

Exit codes only let you block or stay silent. For more control, exit 0 and print a JSON object to stdout instead.

> [!NOTE]
>
> Use exit 2 to block with a stderr message, or exit 0 with JSON for structured control. Choose one approach per hook. For what happens when you mix them, see [Exit code output](/docs/en/hooks#exit-code-output).

For example, a `PreToolUse` hook can deny a tool call and tell Claude why, or escalate it to the user for approval:

```json theme={null}
{
  "hookSpecificOutput": {
    "hookEventName": "PreToolUse",
    "permissionDecision": "deny",
    "permissionDecisionReason": "Use rg instead of grep for better performance"
  }
}
```

With `"deny"`, Claude Code cancels the tool call and feeds `permissionDecisionReason` back to Claude.

On `PreToolUse`, you can also return `"ask"` to show the user the normal permission prompt, or `"allow"` to skip the interactive permission prompt. With `"allow"`, deny and ask rules, including enterprise managed deny lists, still apply, as do prompts for:

* Reads from [network paths](/docs/en/permissions#network-paths)
* MCP tools marked [`requiresUserInteraction`](/docs/en/mcp#require-approval-for-a-specific-tool)
* Calls to [tools an Agent SDK app marks `always_ask`](/docs/en/agent-sdk/custom-tools#require-approval-for-specific-tools), unless the [permission mode approves the call](/docs/en/agent-sdk/typescript#permission-modes-that-can-approve-an-always_ask-call)
* Connector tools [your organization set to `ask`](/docs/en/mcp#organization-controls-on-connector-tools) in sessions where that setting reaches Claude Code

For what `"allow"` does in plan mode, see [Hook approvals in plan mode](/docs/en/permissions#hook-approvals-in-plan-mode). For auto mode, see [Hook approvals in auto mode](/docs/en/permissions#hook-approvals-in-auto-mode).

A fourth value, `"defer"`, is available in [non-interactive mode](/docs/en/headless) with the `-p` flag. Returning it ends the turn with the tool call preserved, so an Agent SDK wrapper can collect input and resume. See [Defer a tool call for later](/docs/en/hooks#defer-a-tool-call-for-later) in the reference.

A `PreModelSwitch` hook returns the same `permissionDecision` field: `"allow"` lets a model switch proceed, and `"deny"` cancels it. `"ask"` has you confirm the switch when you run `/model` in an interactive session; everywhere else, Claude Code treats `"ask"` as a refusal. See [PreModelSwitch decision control](/docs/en/hooks#premodelswitch-decision-control).

Other events use different decision patterns. For example, `PostToolUse` and `Stop` hooks use a top-level `decision: "block"` field, while `PermissionRequest` uses `hookSpecificOutput.decision.behavior`. See the [summary table](/docs/en/hooks#decision-control) in the reference for a full breakdown by event.

For `UserPromptSubmit` hooks, use `hookSpecificOutput.additionalContext` instead to inject text into Claude's context. Nest `additionalContext` inside `hookSpecificOutput`; if you place it at the top level of the JSON, Claude Code silently ignores it. For example, this output adds the current branch state to every prompt:

```json theme={null}
{
  "hookSpecificOutput": {
    "hookEventName": "UserPromptSubmit",
    "additionalContext": "Current branch: release-42. Deploy freeze until Friday."
  }
}
```

See [UserPromptSubmit decision control](/docs/en/hooks#userpromptsubmit-decision-control) for the full output shape, including blocking prompts and setting the session title.

Hooks with `type: "prompt"` handle output differently: see [Prompt-based hooks](#prompt-based-hooks).

### Filter hooks with matchers

Without a matcher, a hook fires on every occurrence of its event. Matchers let you narrow that down. For example, if you want to run a formatter only after file edits, not after every tool call, add a matcher to your `PostToolUse` hook:

```json theme={null}
{
  "hooks": {
    "PostToolUse": [
      {
        "matcher": "Edit|Write",
        "hooks": [
          { "type": "command", "command": "prettier --write ..." }
        ]
      }
    ]
  }
}
```

The `"Edit|Write"` matcher fires only when Claude uses the `Edit` or `Write` tool, not when it uses `Bash`, `Read`, or any other tool. A comma separates alternatives the same way, so `"Edit, Write"` is equivalent. See [Matcher patterns](/docs/en/hooks#matcher-patterns) for how plain names and regular expressions are evaluated.

> [!NOTE]
>
> Claude can also create or modify files by running shell commands. If your hook must see every file change, such as for compliance scanning or audit logging, add a [`Stop`](/docs/en/hooks#stop) hook that scans the working tree once per turn. For per-call coverage instead, also match `Bash|PowerShell` and have your script list modified and untracked files with `git status --porcelain`. The [PowerShell hook input section](/docs/en/hooks#powershell) explains why matching `Bash` alone is not enough. To run a hook when a specific file changes on disk, whatever wrote it, use a [FileChanged](/docs/en/hooks#filechanged) hook.

Each event type matches on a specific field:

| Event | What the matcher filters | Example matcher values |
| :- | :- | :- |
| `PreToolUse`, `PostToolUse`, `PostToolUseFailure`, `PermissionRequest`, `PermissionDenied` | tool name | `Bash`, `Edit\|Write`, `mcp__.*` |
| `SessionStart` | how the session started | `startup`, `resume`, `clear`, `compact`, `fork` |
| `Setup` | which CLI flag triggered setup | `init`, `maintenance` |
| `SessionEnd` | why the session ended | `clear`, `resume`, `logout`, `prompt_input_exit`, `other` |
| `Notification` | notification type | `permission_prompt`, `idle_prompt`, `auth_success`, `auth_storage_failure`, `elicitation_dialog`, `elicitation_url_dialog`, `elicitation_complete`, `elicitation_response`, `agent_needs_input`, `agent_completed`, `quota_auto_resume_fired`, `quota_auto_resume_stale`, `quota_auto_resume_disabled`, `plugin_notification` |
| `SubagentStart` | agent type | `general-purpose`, `Explore`, `Plan`, or custom agent names |
| `PreCompact`, `PostCompact` | what triggered compaction | `manual`, `auto` |
| `PreModelSwitch`, `PostModelSwitch` | canonical name of the model the session switches to, as described under [PreModelSwitch](/docs/en/hooks#premodelswitch) | `claude-opus-5`, `claude-opus-4-6\|claude-opus-5`, `.*opus.*` |
| `SubagentStop` | agent type | same values as `SubagentStart` |
| `ConfigChange` | configuration source | `user_settings`, `project_settings`, `local_settings`, `policy_settings`, `skills` |
| `DirectoryAdded` | how the directory was added | `slash_command`, `register_repo_root` |
| `StopFailure` | error type | `rate_limit`, `authentication_failed`, `oauth_org_not_allowed`, `account_on_hold`, `billing_error`, `invalid_request`, `model_not_found`, `server_error`, `max_output_tokens`, `cloud_credential_error`, `unknown` |
| `Interrupt` | interrupt source | `user`, `session`, `system` |
| `InstructionsLoaded` | load reason | `session_start`, `nested_traversal`, `path_glob_match`, `include`, `compact` |
| `Elicitation` | MCP server name | your configured MCP server names |
| `ElicitationResult` | MCP server name | same values as `Elicitation` |
| `FileChanged` | literal filenames to watch (see [FileChanged](/docs/en/hooks#filechanged)) | `.envrc\|.env` |
| `UserPromptExpansion` | command name | your skill or command names |
| `PreSkillShellCommand` | tool that runs the command | `Bash`, `PowerShell` |
| `UserPromptSubmit`, `PostToolBatch`, `Stop`, `TeammateIdle`, `TaskCreated`, `TaskCompleted`, `WorktreeCreate`, `WorktreeRemove`, `CwdChanged`, `MessageDisplay` | no matcher support | always fires on every occurrence |

The tabs below show a few more matchers on different event types.

> [tab] Log successful Bash commands
>
> Match only `Bash` tool calls and log each successful command to a file. The `PostToolUse` event fires after a command succeeds, so `tool_input.command` contains what ran. The hook receives the event data as JSON on stdin, and `jq -r '.tool_input.command'` extracts only the command string, which `>>` appends to the log file:
>
> ```json theme={null}
> {
>   "hooks": {
>     "PostToolUse": [
>       {
>         "matcher": "Bash",
>         "hooks": [
>           {
>             "type": "command",
>             "command": "jq -r '.tool_input.command' >> ~/.claude/command-log.txt"
>           }
>         ]
>       }
>     ]
>   }
> }
> ```

> [tab] Match MCP tools
>
> MCP tools use a different naming convention than built-in tools: `mcp__<server>__<tool>`, where `<server>` is the MCP server name and `<tool>` is the tool it provides. For example, `mcp__github__search_repositories` or `mcp__filesystem__read_file`. Tools from a [plugin-bundled server](/docs/en/mcp#plugin-provided-mcp-servers) use a scoped server segment instead, such as `mcp__plugin_my-plugin_db__query`. Use a regex matcher to target all tools from a specific server, or match across servers with a pattern like `mcp__.*__write.*`. See [Match MCP tools](/docs/en/hooks#match-mcp-tools) in the reference for the full list of examples.
>
> The command below extracts the tool name from the hook's JSON input with `jq` and writes it to stderr. Writing to stderr keeps stdout clean for JSON output and sends the message to the [debug log](/docs/en/hooks#debug-hooks):
>
> ```json theme={null}
> {
>   "hooks": {
>     "PreToolUse": [
>       {
>         "matcher": "mcp__github__.*",
>         "hooks": [
>           {
>             "type": "command",
>             "command": "echo \"GitHub tool called: $(jq -r '.tool_name')\" >&2"
>           }
>         ]
>       }
>     ]
>   }
> }
> ```

> [tab] Clean up on session end
>
> The `SessionEnd` event supports matchers on the reason the session ended. This hook only fires on the `clear` reason, set when you run `/clear`, not on normal exits:
>
> ```json theme={null}
> {
>   "hooks": {
>     "SessionEnd": [
>       {
>         "matcher": "clear",
>         "hooks": [
>           {
>             "type": "command",
>             "command": "rm -f /tmp/claude-scratch-*.txt"
>           }
>         ]
>       }
>     ]
>   }
> }
> ```

#### Filter by tool name and arguments with the `if` field

The `if` field uses [permission rule syntax](/docs/en/permissions#permission-rule-syntax) to filter hooks by tool name and arguments together.

Add a pattern in parentheses, such as `Bash(git *)`, after these tool names:

* **`Bash`, `PowerShell`, [`Monitor`](/docs/en/hooks#match-monitor-commands)**: matches the command
* **`Read`, `Edit`, `Write`, `NotebookEdit`**: matches the file path. To cover `Edit` and `Write`, use two handlers: `"Edit(*.ts)"` and `"Write(*.ts)"`
* **`Grep`, `Glob`**: matches the call's `pattern` argument

For other tools, use the tool's full name alone and check the input in your script.

The following configuration runs a hook when Claude uses `git` commands:

```json theme={null}
{
  "hooks": {
    "PreToolUse": [
      {
        "matcher": "Bash",
        "hooks": [
          {
            "type": "command",
            "if": "Bash(git *)",
            "command": "\"$CLAUDE_PROJECT_DIR\"/.claude/hooks/check-git-policy.sh"
          }
        ]
      }
    ]
  }
}
```

Whether your hook command runs depends on the shape of your `if` pattern and the Bash command Claude is invoking:

| `if` pattern | Bash command | Hook runs? | Why |
| :- | :- | :- | :- |
| `Bash(git *)` | `git push` | yes | command name matches |
| `Bash(git *)` | `npm test && git push` | yes | each subcommand is checked; `git push` matches |
| `Bash(git *)` | `echo $(git log)` | yes | commands inside `$()` and backticks are checked; `git log` matches |
| `Bash(git *)` | `echo $(date)` | no | no subcommand matches `git *` |
| `Bash(git push *)` | `echo $(date)` | yes | patterns that specify more than the command name run the hook anyway on `$()`, backticks, or `$VAR` |

When Claude Code can't split the Bash input into subcommands, it runs your hook without applying the pattern. The [Bash matching table](/docs/en/hooks#bash-if-matching) covers the command shapes Claude Code can and can't narrow by subcommand. Because the filter is best-effort, use the [permission system](/docs/en/permissions) rather than a hook to enforce an allow or deny.

To match multiple tool names, use separate handlers each with its own `if` value, or match at the `matcher` level where pipe alternation is supported.

> [!NOTE]
>
> `if` only works on `PreToolUse`, `PostToolUse`, `PostToolUseFailure`, `PermissionRequest`, `PermissionDenied`, and `PreSkillShellCommand`. If you add it on any other event, the hook doesn't run.

### Configure hook location

Where you add a hook determines its scope:

| Location | Scope | Shareable |
| :- | :- | :- |
| `~/.claude/settings.json` | All your projects | No, local to your machine |
| `.claude/settings.json` | Single project | Yes, can be committed to the repo |
| `.claude/settings.local.json` | Single project | No, gitignored when Claude Code saves a setting to it |
| Managed policy settings | Organization-wide | Yes, admin-controlled |
| [Plugin](/docs/en/plugins/overview) `hooks/hooks.json` | When plugin is enabled | Yes, bundled with the plugin |
| [Skill](/docs/en/skills) frontmatter | See [Hooks in skills and agents](/docs/en/hooks#hooks-in-skills-and-agents) | Yes, defined in the skill file |
| [Subagent](/docs/en/sub-agents) frontmatter | While that subagent is running | Yes, defined in the subagent file |

Run [`/hooks`](/docs/en/hooks#the-%2Fhooks-menu) in Claude Code to browse your configured hooks grouped by event.

To disable hooks, set `"disableAllHooks": true` in your settings file. Claude Code reads the value left after [settings precedence](/docs/en/hooks#disable-or-remove-hooks) applies, so a project's settings file can override yours. Hooks configured in managed settings still run unless `disableAllHooks` is also set there. For the full reach of each level, see [`disableAllHooks`](/docs/en/settings-reference#disableallhooks).

If you edit settings files directly while Claude Code is running, the file watcher normally picks up hook changes automatically.

## Prompt-based hooks

For decisions that require judgment rather than deterministic rules, use `type: "prompt"` hooks. Instead of running a shell command, Claude Code sends your prompt and the hook's input data to a Claude model to make the decision. You can specify a different model with the `model` field if you need more capability.

The model's only job is to return its decision as JSON:

* `"ok": true`: Claude Code handles the action as it would without this hook, so permission prompts still apply
* `"ok": false`: what happens depends on the event:
  * `Stop` and `SubagentStop`: the `reason` is fed back to Claude so it keeps working, unless the response also sets `"impossible": true` to mark the condition as one that can never be satisfied, in which case Claude Code allows the stop and the turn ends
  * `PreToolUse`: the tool call is denied; by default the turn ends and the deny `reason` appears in the chat as a warning line. Set `continueOnBlock: true` on the hook to instead return the `reason` to Claude as the tool error, so it can adjust and continue
  * `PostToolUse`: by default the turn ends and the `reason` appears in the chat as a warning line. Set `continueOnBlock: true` to feed the `reason` back to Claude and continue the turn instead
  * `PostToolBatch`, `UserPromptSubmit`, and `UserPromptExpansion`: the turn ends and the `reason` appears in the chat as a warning line

This example uses a `Stop` hook to ask the model whether all requested tasks are complete. If the model returns `"ok": false` because some requested tasks aren't complete yet, Claude receives the `reason` and keeps working:

```json theme={null}
{
  "hooks": {
    "Stop": [
      {
        "hooks": [
          {
            "type": "prompt",
            "prompt": "Check if all tasks are complete. If not, respond with {\"ok\": false, \"reason\": \"what remains to be done\"}."
          }
        ]
      }
    ]
  }
}
```

For full configuration options, see [Prompt-based hooks](/docs/en/hooks#prompt-based-hooks) in the reference.

## Agent-based hooks

> [!WARNING]
>
> Agent hooks are experimental. Behavior and configuration may change in future releases. For production workflows, prefer [command hooks](/docs/en/hooks#command-hook-fields).

When verification requires inspecting files or running commands, use `type: "agent"` hooks. Unlike prompt hooks, which make a single LLM call, agent hooks spawn a subagent that can read files, search code, and use other tools to verify conditions before returning a decision.

Agent hooks use the `"ok"` / `"reason"` response format and run for up to 50 tool-use turns. They don't support the prompt-hook `impossible` field. On `ok: false`, Claude Code handles an agent hook the way it handles a prompt hook with `continueOnBlock: true` on the same event, so on `PreToolUse` and `PostToolUse` the turn continues; agent hooks have no `continueOnBlock` field.

This example verifies that tests pass before allowing Claude to stop, and uses the `$ARGUMENTS` placeholder to insert the hook's JSON input into the prompt:

```json theme={null}
{
  "hooks": {
    "Stop": [
      {
        "hooks": [
          {
            "type": "agent",
            "prompt": "Verify that all unit tests pass. Run `npm test` and check the results. $ARGUMENTS",
            "timeout": 120
          }
        ]
      }
    ]
  }
}
```

> [!NOTE]
>
> To let the hook run your tests, add an [allow rule](/docs/en/permissions#bash) such as `Bash(npm test *)`.

Use prompt hooks when the hook input data alone is enough to make a decision. Use agent hooks when you need to verify something against the actual state of the codebase.

For full configuration options, see [Agent-based hooks](/docs/en/hooks#agent-based-hooks) in the reference.

## HTTP hooks

Use `type: "http"` hooks to POST event data to an HTTP endpoint instead of running a shell command. The endpoint receives the same JSON that a command hook would receive on stdin, and returns results through the HTTP response body using the same JSON format.

HTTP hooks are useful when you want a web server, cloud function, or external service to handle hook logic, such as a team's shared audit service.

The configuration below sends [`PostToolUse`](/docs/en/hooks#posttooluse) events to an audit service, authenticating with a token from the `MY_TOKEN` environment variable:

```json theme={null}
{
  "hooks": {
    "PostToolUse": [
      {
        "hooks": [
          {
            "type": "http",
            "url": "https://hooks.example.com/tool-use",
            "headers": {
              "Authorization": "Bearer $MY_TOKEN"
            },
            "allowedEnvVars": ["MY_TOKEN"]
          }
        ]
      }
    ]
  }
}
```

Your endpoint responds with a JSON body in the same [output format](/docs/en/hooks#json-output) as command hooks, and Claude Code also checks the response status:

* **2xx status**: to block a tool call, return the appropriate `hookSpecificOutput` fields in the body.
* **Any other status, or the request fails**: Claude Code reports a [non-blocking error](/docs/en/hooks#exit-code-output) and lets the action continue, unless the hook is one [whose failure blocks the action](/docs/en/hooks#block-the-action-when-a-hook-fails). To make a failed endpoint block the action, set [`onFailure: "block"`](/docs/en/hooks#block-the-action-when-a-hook-fails) on the hook.

Header values support environment variable interpolation using `$VAR_NAME` or `${VAR_NAME}` syntax. Only variables listed in the `allowedEnvVars` array are resolved; all other `$VAR` references remain empty.

For full configuration options and response handling, see [HTTP hooks](/docs/en/hooks#http-hook-fields) in the reference.

## Limitations and troubleshooting

### Limitations

Keep these constraints in mind when designing hooks:

* Command hooks communicate through stdout, stderr, and exit codes only. They can't trigger `/` commands or tool calls. Text returned via `additionalContext` is injected as a [system reminder](/docs/en/glossary#system-reminder) that Claude reads as plain text. HTTP hooks communicate through the response body instead.
* Hook timeouts vary by type. Override per hook with the `timeout` field in seconds.
  * `command`, `http`, `mcp_tool`: 10 minutes. Claude Code lowers this default to 30 seconds for `UserPromptSubmit`, `Interrupt`, `PreModelSwitch`, and `PostModelSwitch` hooks, and to 10 seconds for `MessageDisplay`.
  * `prompt`: 30 seconds.
  * `agent`: 60 seconds, or 30 on `UserPromptSubmit`.
  * [`SessionEnd`](/docs/en/hooks#sessionend) hooks of any type share a 1.5-second budget. If your settings set a longer per-hook `timeout`, Claude Code raises the budget to match, up to 60 seconds.
* `PostToolUse` hooks can't undo actions since the tool has already executed.
* [`PermissionRequest`](/docs/en/hooks#permissionrequest) hooks fire when Claude Code is about to ask you for permission. In a [`-p` run](/docs/en/headless) with no [permission host](/docs/en/headless#turn-off-permission-prompts-in-unattended-runs), outside [`dontAsk` mode](/docs/en/permission-modes#allow-only-pre-approved-tools-with-dontask-mode), a call that would prompt you is denied unless something approves it, such as one of these hooks.
* `Stop` hooks fire whenever Claude finishes responding. They don't fire on user interrupts. For those, use [Interrupt](/docs/en/hooks#interrupt). API errors fire [StopFailure](/docs/en/hooks#stopfailure) instead of `Stop`.
* When multiple `PreToolUse` hooks return [`updatedInput`](/docs/en/hooks#pretooluse) to rewrite a tool's input, Claude Code doesn't merge the rewrites or guarantee which rewrite the tool runs with. Avoid having more than one hook rewrite the same tool's input.

### Hooks and permission modes

With a hook in a settings file or a plugin's `hooks/hooks.json` you can't loosen restrictions past what permission rules allow, and a hook's `"deny"` holds in every permission mode:

* **What still holds over `"allow"`**: a hook returning `"allow"` doesn't bypass deny rules from settings, and it can't suppress the prompt for:

  * Reads from [network paths](/docs/en/permissions#network-paths)
  * MCP tools marked [`requiresUserInteraction`](/docs/en/mcp#require-approval-for-a-specific-tool)
  * Calls to [tools an Agent SDK app marks `always_ask`](/docs/en/agent-sdk/custom-tools#require-approval-for-specific-tools), unless the [permission mode approves the call](/docs/en/agent-sdk/typescript#permission-modes-that-can-approve-an-always_ask-call)
  * Connector tools [your organization set to `ask`](/docs/en/mcp#organization-controls-on-connector-tools) in sessions where that setting reaches Claude Code

  In [plan mode](/docs/en/permissions#hook-approvals-in-plan-mode), if your `PreToolUse` hook returns `"allow"` for a file edit, you get the same prompt, block, or approval the edit would get with no hook. To lift this limit on hook approvals, [approve the plan](/docs/en/permission-modes#review-and-approve-a-plan) or switch to another permission mode.

  For what `"allow"` does in auto mode, see [Hook approvals in auto mode](/docs/en/permissions#hook-approvals-in-auto-mode).
* **`"deny"` in every permission mode**: a hook that returns `permissionDecision: "deny"` blocks the tool even in `bypassPermissions` mode or with `--dangerously-skip-permissions`. `PreToolUse` hooks fire before any permission-mode check, in every [permission mode](/docs/en/permission-modes), including `dontAsk`. This lets you enforce policy that users can't bypass by changing their permission mode.

> [!NOTE]
>
> Your machine might lack [managed settings](/docs/en/settings#check-what-your-organization-enforces) and a [`managed-mcp.json` file](/docs/en/managed-mcp#deploy-managed-mcp-json), and your session might not use [`/login` credentials](/docs/en/authentication#authentication-precedence) for a Team or Enterprise plan. In that setup, a [mod](/docs/en/plugins/mods/overview) can approve a call your `PreToolUse` hook blocked. A session that runs on an API key or a long-lived [`CLAUDE_CODE_OAUTH_TOKEN`](/docs/en/authentication#generate-a-long-lived-token) instead isn't using that login, even when that login is stored.
>
> In plan mode, a mod can approve such a blocked call only when it's read-only, so not a file edit. For the cases where a mod's approval doesn't get past your rules and hooks, see [Extend permissions with hooks](/docs/en/permissions#precedence-among-rules-hooks-and-mods).

### Hook not firing

The hook is configured but never executes.

* Run `/hooks` and confirm the hook appears under the correct event. For a hook defined in managed settings, [check that the policy is in force](/docs/en/managed-settings#check-that-a-policy-is-in-force) instead
* For a hook in a skill's frontmatter, invoke the skill or ask Claude to, then run `/hooks` again. `/hooks` doesn't list hooks from a skill that hasn't been invoked in the session. If `/hooks` still doesn't list the hook, check for other causes, such as [frontmatter that didn't parse](/docs/en/skills#skill-not-triggering) or one of the [limits on skill hooks](/docs/en/hooks#limits-on-skill-hooks)
* Check that the matcher pattern matches the tool name exactly. Matchers are case-sensitive
* Verify you're triggering the right event type: `PreToolUse` fires before tool execution, `PostToolUse` fires after. A `PermissionRequest` hook fires when Claude Code is about to ask you for permission; see the [limitations](#limitations) for the non-interactive cases

### Hook error in output

You see a message such as `PreToolUse:Bash hook failed` or `PreToolUse:Bash hook error: ...` in the transcript.

* Your script exited with a non-zero code unexpectedly. Test it manually by piping sample JSON:
  ```bash theme={null}
  echo '{"tool_name":"Bash","tool_input":{"command":"ls"}}' | ./my-hook.sh
  echo $?  # Check the exit code
  ```
* If you see "command not found", use absolute paths or `${CLAUDE_PROJECT_DIR}` to reference scripts. To avoid shell quoting entirely, add `"args": []` to switch to [exec form](/docs/en/hooks#exec-form-and-shell-form), which spawns the script directly without a shell
* If you see "jq: command not found", install `jq` or use Python/Node.js for JSON parsing
* If the message includes `blocking because Git Bash wasn't found`, you're on Windows, Claude Code didn't find Git Bash, and the failed or timed-out hook blocked the tool call. See [Failed hooks on Windows without Git Bash](/docs/en/hooks#failed-hooks-on-windows-without-git-bash) for the fixes
* If the notice shows a JSON validation message, your hook's stdout parsed as JSON but failed schema validation. If it shows a JSON parse message, the stdout looked like a JSON object but wasn't valid JSON. Both happen even on exit 0.

  To fix a parse failure, build the payload with a JSON encoder such as `jq` instead of string concatenation, so quotes and backslashes inside values are escaped. The reference's [Exit code output](/docs/en/hooks#exit-code-output) section covers the exit-code and JSON combinations
* If the script isn't running at all, make it executable: `chmod +x ./my-hook.sh`

### `/hooks` shows no hooks configured

You edited a settings file but the hooks don't appear in the menu.

* File edits are normally picked up automatically. If they haven't appeared after a few seconds, the file watcher may have missed the change: restart your session to force a reload.
* Verify your JSON is valid: trailing commas and comments aren't allowed
* Confirm the settings file is in the correct location: `.claude/settings.json` for project hooks, `~/.claude/settings.json` for global hooks
* If the menu shows `Only hooks from managed settings run here`, your organization has set [`allowManagedHooksOnly`](/docs/en/settings-reference#allowmanagedhooksonly). Hooks in your user, project, and local settings files don't run and aren't listed

### Stop hook hits the block cap

Claude keeps working instead of stopping, then ends the turn with a warning that the Stop hook blocked too many consecutive times.

Claude Code overrides a Stop hook after it blocks eight times in a row with no tool call from Claude in between. Your hook script needs to check whether it already triggered a continuation. Parse the `stop_hook_active` field from the JSON input and exit early if it's `true`:

```bash theme={null}
#!/bin/bash
INPUT=$(cat)
if [ "$(echo "$INPUT" | jq -r '.stop_hook_active')" = "true" ]; then
  exit 0  # Allow Claude to stop
fi
# ... rest of your hook logic
```

If your hook legitimately needs more than eight iterations to converge, raise the cap with [`CLAUDE_CODE_STOP_HOOK_BLOCK_CAP`](/docs/en/env-vars).

### Hook JSON has no effect

Your hook prints valid JSON, but the decision doesn't take effect and no error appears in the transcript. Check which cause applies:

* **Extra output before the JSON**: something else writes to stdout first, usually an unconditional `echo` in your shell profile, so the output no longer starts with `{`. See [Shell profile output before the JSON](#shell-profile-output-before-the-json).
* **A field at the wrong level**: compare each field's placement against the [JSON output](/docs/en/hooks#json-output) format. For example, `permissionDecision` belongs inside `hookSpecificOutput`, not at the top level. See [Fields at the wrong level](#fields-at-the-wrong-level).

#### Shell profile output before the JSON

Hooks run in non-interactive shells, but Git Bash and some configurations, such as `BASH_ENV` pointing at `~/.bashrc`, still source your profile, and anything the profile prints reaches stdout ahead of your hook's JSON:

```text theme={null}
Shell ready on arm64
{"decision": "block", "reason": "Not allowed"}
```

Unless the hook is [async](/docs/en/hooks#how-async-hooks-execute), Claude Code reads output that doesn't start with `{` as plain text, so your JSON is ignored. Because the hook exited 0, the transcript shows no error either. To check for this cause, start Claude Code with `claude --debug`, trigger the hook, and search the [debug log](/docs/en/hooks#debug-hooks) for `Hook output does not start with {`. To fix it, wrap the `echo` statements in your profile so they run only in interactive shells:

```bash theme={null}
# In ~/.zshrc or ~/.bashrc
if [[ $- == *i* ]]; then
  echo "Shell ready"
fi
```

The `$-` variable contains shell flags, and `i` means interactive. Hooks run in non-interactive shells, so the echo is skipped.

#### Fields at the wrong level

When your hook returns `permissionDecision` or `additionalContext` at the top level instead of inside `hookSpecificOutput`, the JSON still parses, and Claude Code ignores the misplaced fields without reporting an error. To see which fields it ignored, start Claude Code with `claude --debug` and search the [debug log](/docs/en/hooks#debug-hooks) for `Hook JSON output had unrecognized keys`.

### Check what a hook did

Press `Ctrl+O` to open the transcript view and look for the hook's outcome:

* **Success**: look for any `systemMessage` text from your hook on [events that show it](/docs/en/hooks#json-output). For a `Stop` hook's `additionalContext` field, look for a `Stop hook says` line.
  * To confirm the hook ran, check for its effect, like a reformatted file
* **Blocking error**: on most events you see the message that came with the block, for example `Blocked: rm commands are not allowed`. On a few events, such as `ConfigChange` and `Elicitation`, you see no message.
* **Non-blocking error**: if you see a `PreToolUse:<tool> hook failed` notice with your hook's stderr under it, your hook didn't stop the call. On some events, such as `Notification`, you see no notice when a [synchronous](/docs/en/hooks#run-hooks-in-the-background) command hook fails.

To look up what each exit code does, see [Exit code output](/docs/en/hooks#exit-code-output).

For execution details, read the [debug log](/docs/en/hooks#debug-hooks). Start Claude Code with `claude --debug-file /tmp/claude.log` to write to a known path, then `tail -f /tmp/claude.log` in another terminal. If you started without that flag, run `/debug` mid-session to enable logging and find the log path.

## Learn more

* [Hooks reference](/docs/en/hooks): full event schemas, JSON output format, async hooks, and MCP tool hooks
* [Security considerations](/docs/en/hooks#security-considerations): review before deploying hooks in shared or production environments
* [Bash command validator example](https://github.com/anthropics/claude-code/blob/main/examples/hooks/bash_command_validator_example.py): complete reference implementation