# How Claude Code works
Source: https://code.claude.com/docs/en/how-claude-code-works

Understand the agentic loop, built-in tools, and how Claude Code interacts with your project.

Claude Code is an agentic assistant that runs in your terminal. While it excels at coding, it can help with anything you can do from the command line: writing docs, running builds, searching files, researching topics, and more.

This guide covers the core architecture, built-in capabilities, and [tips for working effectively](#work-effectively-with-claude-code). For step-by-step walkthroughs, see [Common workflows](/docs/en/common-workflows). For extensibility features like skills, MCP, and hooks, see [Extend Claude Code](/docs/en/features-overview).

## The agentic loop

When you give Claude a task, it works through three phases: **gather context**, **take action**, and **verify results**. These phases blend together. Claude uses tools throughout, whether searching files to understand your code, editing to make changes, or running tests to check its work.

![Diagram of the agentic loop: Your prompt leads to Claude gathering context, taking action, verifying results, and repeating until task complete. You can interrupt at any point.](https://mintcdn.com/claude-code/gL7ZNMqlDOLl_1GR/images/agentic-loop.svg?fit=max\&auto=format\&n=gL7ZNMqlDOLl_1GR\&q=85\&s=dfb74e217ab2560761b3813e66d2998f)

The loop adapts to what you ask. A question about your codebase might only need context gathering. A bug fix cycles through all three phases repeatedly. A refactor might involve extensive verification. Claude decides what each step requires based on what it learned from the previous step, chaining dozens of actions together and course-correcting along the way.

You're part of this loop too. You can interrupt at any point to steer Claude in a different direction, provide additional context, or ask it to try a different approach.

The agentic loop is powered by two components: [models](#models) that reason and [tools](#tools) that act. Claude Code is the layer around the model that provides the tools and manages the context the model sees. This surrounding layer is what the term agentic harness refers to.

### Models

Claude Code uses [Claude models](https://platform.claude.com/docs/en/models/overview) to understand your code and reason about tasks. Claude can read code in any language, understand how components connect, and figure out what needs to change to accomplish your goal. For complex tasks, it breaks work into steps, executes them, and adjusts based on what it learns.

When this guide says "Claude chooses" or "Claude decides," it's referring to the Claude model. To change or configure models, see [Model configuration](/docs/en/model-config).

### Tools

Tools are what make Claude Code agentic. Without tools, Claude can only respond with text. With tools, Claude can act: read your code, edit files, run commands, search the web, and interact with external services. Each tool use returns information that feeds back into the loop, informing Claude's next decision.

The built-in tools generally fall into five categories, each representing a different kind of agency.

| Category | What Claude can do |
| - | - |
| **File operations** | Read files, edit code, create new files, rename and reorganize |
| **Search** | Find files by pattern, search content with regex, explore codebases |
| **Execution** | Run shell commands, start servers, run tests, use git |
| **Web** | Search the web, fetch documentation, look up error messages |
| **Code intelligence** | See type errors and warnings after edits, jump to definitions, find references (requires [code intelligence plugins](/docs/en/plugins/code-intelligence)) |

These are the primary capabilities. Claude also has tools for spawning subagents, asking you questions, and other orchestration tasks. See [Tools available to Claude](/docs/en/tools-reference) for the complete list.

Claude chooses which tools to use based on your prompt and what it learns along the way. When you say "fix the failing tests," Claude might:

1. Run the test suite to see what's failing
2. Read the error output
3. Search for the relevant source files
4. Read those files to understand the code
5. Edit the files to fix the issue
6. Run the tests again to verify

Each tool use gives Claude new information that informs the next step. This is the agentic loop in action.

**Extending the base capabilities:** The built-in tools are the foundation. You can extend what Claude knows with [skills](/docs/en/skills), connect to external services with [MCP](/docs/en/mcp), automate workflows with [hooks](/docs/en/hooks), and offload tasks to [subagents](/docs/en/sub-agents). These extensions form a layer on top of the core agentic loop. See [Extend Claude Code](/docs/en/features-overview) for guidance on choosing the right extension for your needs.

## What Claude can access

When you run `claude` in a directory, Claude Code gains access to:

* **Your project.** Files in your directory and subdirectories, plus files elsewhere, depending on your [permission mode](/docs/en/permission-modes).
* **Your terminal.** Any command you could run: build tools, git, package managers, system utilities, scripts. If you can do it from the command line, Claude can too.
* **Your git state.** Current branch, uncommitted changes, and recent commit history.
* **Your [CLAUDE.md](/docs/en/memory).** A markdown file where you store project-specific instructions, conventions, and context that Claude should know every session. If your repository has an AGENTS.md for other coding agents, Claude [can read that](/docs/en/memory#agents-md) in place of a CLAUDE.md.
* **[Auto memory](/docs/en/memory#auto-memory).** Learnings Claude saves automatically as you work, like your preferences. The first 200 lines or 25KB of MEMORY.md, whichever comes first, load at session start while auto memory is on.
* **Extensions you configure.** [MCP servers](/docs/en/mcp) for external services, [skills](/docs/en/skills) for workflows, [subagents](/docs/en/sub-agents) for delegated work, and [Claude in Chrome](/docs/en/chrome) for browser interaction.

Because Claude sees your whole project, it can work across it. When you ask Claude to "fix the authentication bug," it searches for relevant files, reads multiple files to understand context, makes coordinated edits across them, runs tests to verify the fix, and commits the changes if you ask. This is different from inline code assistants that only see the current file.

## Environments and interfaces

An execution environment is the machine where Claude edits files and runs commands. An interface is where you send Claude prompts and see its work, such as the terminal or the desktop app.

### Execution environments

Claude Code can run in these environments, each with different tradeoffs for where your code executes.

| Environment | Where code runs | Use case |
| - | - | - |
| **Local** | Your machine | Default. Full access to your files, tools, and environment |
| **Cloud** | Anthropic-managed VMs, or [self-hosted environments](/docs/en/self-hosted-environments) your organization operates | Offload tasks, work on repos you don't have locally |
| **SSH** | A remote machine that you can log in to over SSH, such as a dev box or your own VM | Work on the code on that machine from the desktop app, in an [SSH session](/docs/en/desktop-ssh) |
| **Remote Control** | Your machine, controlled from a browser | Use the web UI while execution and your files stay local |

### Interfaces

You can access Claude Code through the terminal, the [desktop app](/docs/en/desktop), [IDE extensions](/docs/en/vs-code), [claude.ai/code](https://claude.ai/code), [Remote Control](/docs/en/remote-control), and [CI/CD pipelines](/docs/en/github-actions). See [Use Claude Code everywhere](/docs/en/overview#use-claude-code-everywhere) for the list.

## Work with sessions

Claude Code saves your conversation locally as you work. Each message, tool use, and result is written to a plaintext JSONL file under `~/.claude/projects/`, which enables [rewinding](#undo-changes-with-checkpoints), [resuming, and forking](#resume-or-fork-sessions) sessions. Claude Code also snapshots the files Claude edits. For paths, retention, and how to clear this data, see [application data in `~/.claude`](/docs/en/claude-directory#application-data).

**Sessions are independent.** Each new session starts with a fresh context window, without the conversation history from previous sessions. Claude can persist learnings across sessions using [auto memory](/docs/en/memory#auto-memory), and you can add your own persistent instructions in [CLAUDE.md](/docs/en/memory).

### Work across branches

Each Claude Code conversation is a session tied to your current directory. The `/resume` picker shows sessions from the current worktree by default, with keyboard shortcuts to widen the list to other worktrees or projects. See [Manage sessions](/docs/en/sessions#use-the-session-picker) for the full list of picker shortcuts and how name resolution works.

Claude sees your current branch's files. When you switch branches, Claude sees the new branch's files, but your conversation history stays the same.

Since sessions are tied to directories, you can run parallel Claude sessions by using [git worktrees](/docs/en/worktrees), which create separate directories for individual branches.

### Resume or fork sessions

Resuming a session with `claude --continue` or `claude --resume` reopens it under the same session ID and appends new messages to the existing conversation. Forking with `--fork-session` or `/branch` copies the history into a new session ID, leaving the original unchanged.

![Diagram of session continuity: resume continues the same session, fork creates a new branch with a new ID.](https://mintcdn.com/claude-code/YB7cfQ3GGHWloF2k/images/session-continuity.svg?fit=max\&auto=format\&n=YB7cfQ3GGHWloF2k\&q=85\&s=958e2fd66c1ea78c8f6f0c3125ffe986)

For the resume flags, the `/resume` picker, naming, and what happens when the same session is open in two terminals, see [Manage sessions](/docs/en/sessions).

### The context window

Claude's context window holds your conversation history, file contents, command outputs, [CLAUDE.md](/docs/en/memory), [auto memory](/docs/en/memory#auto-memory), loaded skills, and system instructions. As you work, context fills up. Claude compacts automatically, but instructions from early in the conversation can get lost. Put persistent rules in CLAUDE.md, and run `/context` to see what's using space.

For an interactive walkthrough of what loads and when, see [Explore the context window](/docs/en/context-window).

#### Context Claude Code adds on its own

If Claude follows a rule you didn't write, such as adding a `Co-Authored-By` trailer to a commit, the rule may have come from a [system reminder](/docs/en/glossary#system-reminder). As you work, Claude Code adds its own context to the conversation alongside your messages:

* Your CLAUDE.md files
* The instructions of your [output style](/docs/en/output-styles)
* A note that a file Claude edited earlier has since changed on disk
* The commit and pull request attribution lines

To change or remove the attribution lines, set [`attribution`](/docs/en/settings-reference#attribution). To remove Claude Code's built-in commit and pull request instructions, set [`includeGitInstructions`](/docs/en/settings-reference#includegitinstructions) to `false`. For the other switches, see [Turn off the context your agent replaces](/docs/en/agent-sdk/modifying-system-prompts#turn-off-the-context-your-agent-replaces).

#### When context fills up

Claude Code manages context automatically as you approach the [auto-compact window](/docs/en/model-config#context-window-and-auto-compaction). It compacts the conversation into a summary. The summary keeps your requests and key code snippets, but detailed instructions from early in the conversation may be lost. Put persistent rules in CLAUDE.md.

To control what's preserved during compaction, add a "Compact Instructions" section to CLAUDE.md or run `/compact` with a focus (like `/compact focus on the API changes`).

If a single file or tool output is so large that context refills immediately after each summary, Claude Code stops auto-compacting after a few attempts and shows an error instead of looping. See [Auto-compaction stops with a thrashing error](/docs/en/troubleshooting#auto-compaction-stops-with-a-thrashing-error) for recovery steps.

Run `/context` to see what's using space. MCP tool definitions are deferred by default and loaded on demand via [tool search](/docs/en/mcp#scale-with-mcp-tool-search), so only tool names and server instructions consume context until Claude uses a specific tool.

#### Manage context with skills and subagents

Beyond compaction, you can use other features to control what loads into context.

[Skills](/docs/en/skills) load on demand. Claude sees skill descriptions at session start, but the full content only loads when a skill is used. For skills you invoke manually, set `disable-model-invocation: true` to keep descriptions out of context until you need them. For skills you didn't write, use [`skillOverrides`](/docs/en/skills#override-skill-visibility-from-settings) to do the same from settings.

[Subagents](/docs/en/sub-agents) work in their own context window. A subagent starts fresh unless it's a [fork](/docs/en/sub-agents#fork-the-current-conversation), which starts with a copy of your conversation so far. Either way, the subagent's tool calls stay out of your context, and Claude gets back a summary when the subagent finishes.

See [context costs](/docs/en/features-overview#understand-context-costs) for what each feature costs, and [reduce token usage](/docs/en/costs#reduce-token-usage) for tips on managing context.

## Stay safe with checkpoints and permissions

Claude has two safety mechanisms: checkpoints let you undo file changes, and permissions control what Claude can do without asking.

### Undo changes with checkpoints

Claude Code snapshots the files Claude edits so you can restore those files. See [checkpoint limitations](/docs/en/checkpointing#limitations). If something goes wrong, press `Esc` twice to rewind to a previous state, or ask Claude to undo.

Checkpoints are separate from git and remain available when you resume a conversation. They only cover file changes, and a restore [skips symlinked and hard-linked files](/docs/en/checkpointing#symlinked-and-hard-linked-paths-not-restored). Actions that affect remote systems (databases, APIs, deployments) can't be checkpointed. You control those with your permission mode and permission rules.

### Control what Claude can do

Choose a [permission mode](/docs/en/permission-modes#switch-permission-modes) to set what Claude can do without asking you:

* **Auto**: a classifier reviews most actions in the background and blocks the risky ones instead of asking you. With Claude Code v2.1.283 or later, it's the [built-in starting permission mode](/docs/en/permission-modes#which-mode-a-session-starts-in) for interactive terminal and VS Code sessions. On earlier versions, it's the built-in starting permission mode only on Pro, Max, Ultra, and Team plans.
* **Manual**: Claude asks before file edits and shell commands
* **Accept edits**: Claude edits files and runs common filesystem commands like `mkdir` without asking, and outside a cloud session still asks for other commands that aren't read-only
* **Plan**: Claude explores and proposes a plan before starting the work

You can also allow specific commands in `.claude/settings.json` so Claude doesn't ask each time. This is useful for trusted commands like `npm test` or `git status`. Settings can be scoped from organization-wide policies down to personal preferences. See [Permissions](/docs/en/permissions) for details.

***

## Work effectively with Claude Code

These tips help you get better results from Claude Code. For more on specific prompts, verification, and the rules worth enforcing rather than prompting for, see [Best practices](/docs/en/best-practices).

### Ask Claude Code for help

Claude Code can teach you how to use it. Ask questions like "how do I set up hooks?" or "what's the best way to structure my CLAUDE.md?" and Claude will explain.

Built-in commands also guide you through setup:

* `/init` generates a starter CLAUDE.md for your project
* `/doctor` runs a setup checkup that diagnoses installation and configuration issues and can fix them

### It's a conversation

Claude Code is conversational, so start with what you want, then refine:

```text theme={null}
Fix the login bug
```

\[Claude investigates, tries something]

```text theme={null}
That's not quite right. The issue is in the session handling.
```

\[Claude adjusts approach]

When the first attempt isn't right, you don't start over. You iterate.

#### Interrupt and steer

You can redirect Claude at any point without starting over. Do either of these:

* **Press `Esc`** to stop Claude immediately. The running tool call is canceled and Claude waits for your next instruction. If you have messages queued, Claude Code [sends them next](/docs/en/interactive-mode#queue-messages-while-claude-works).
* **Type a correction and press `Enter`** without stopping Claude. The message shows as queued in the conversation. If Claude is running tool calls, it reads the message as soon as those calls finish, within the same turn, and adjusts before its next step. [Queue messages while Claude works](/docs/en/interactive-mode#queue-messages-while-claude-works) covers when other queued entries are sent.

### Delegate, don't dictate

Think of delegating to a capable colleague. Give context and direction, then trust Claude to figure out the details:

```text theme={null}
The checkout flow is broken for users with expired cards.
The relevant code is in src/payments/. Can you investigate and fix it?
```

You don't need to specify which files to read or what commands to run. Claude figures that out.

## What's next

> [card] [Extend with features](/docs/en/features-overview)
>
> Add skills and MCP connections

> [card] [Common workflows](/docs/en/common-workflows)
>
> Step-by-step guides for typical tasks