# JetBrains IDEs
Source: https://code.claude.com/docs/en/jetbrains

Use Claude Code with JetBrains IDEs including IntelliJ, PyCharm, WebStorm, and more

Claude Code integrates with JetBrains IDEs through a dedicated plugin, providing features like interactive diff viewing, selection context sharing, and more.

## Supported IDEs

The Claude Code plugin works with most JetBrains IDEs, including:

* IntelliJ IDEA
* PyCharm
* Android Studio
* WebStorm
* PhpStorm
* GoLand

## Features

* **Quick launch**: use `Cmd+Esc` (Mac) or `Ctrl+Esc` (Windows/Linux) to open Claude Code directly from your editor, or click the Claude Code button in the UI
* **Diff viewing**: Claude Code opens code changes in the IDE diff viewer instead of the terminal; change this with the **Diff tool** setting in `/config`
* **Selection context**: the current selection or tab in the IDE is automatically shared with Claude Code. To exclude a file with a `Read` deny rule, see [The built-in IDE MCP server](#the-built-in-ide-mcp-server)
* **File reference shortcuts**: use `Cmd+Option+K` (Mac) or `Alt+Ctrl+K` (Linux/Windows) to insert file references such as `@src/auth.ts#L1-99`
* **Diagnostic sharing**: Claude reads the IDE's inspection diagnostics, such as lint and syntax errors, by calling the [`getDiagnostics` tool](#the-built-in-ide-mcp-server); Claude Code doesn't request diagnostics from the plugin on its own after edits

## Installation

The plugin runs the `claude` command in your IDE's integrated terminal and connects to it. It does not bundle its own copy of the CLI, so install both pieces:

**1. Install the Claude Code CLI**

Follow the [quickstart](/docs/en/quickstart) to install the CLI if you haven't already. The plugin shows a "Cannot launch Claude Code" notification when `claude` isn't on your PATH.

**2. Install the JetBrains plugin**

Install the [Claude Code plugin](https://plugins.jetbrains.com/plugin/27310-claude-code-beta-) from the JetBrains Marketplace and restart your IDE.

> [!NOTE]
>
> The JetBrains Marketplace is third-party software, which Anthropic doesn't endorse, maintain, or audit. Anthropic submits the Claude Code plugin for publication to the JetBrains Marketplace.

If `claude` is installed somewhere your IDE can't find, set the full path in the plugin's [Claude command setting](#general-settings).

Claude Code works with any paid Claude subscription (Pro, Max, Ultra, Team, or Enterprise) or a Claude Console account, and no API key is required. You'll be prompted to [log in](/docs/en/authentication#log-in-to-claude-code) the first time you run `claude`.

## Usage

### Run Claude Code from your IDE

Run `claude` from your IDE's integrated terminal, and all integration features will be active.

### Connect from an external terminal

To connect Claude Code to your JetBrains IDE from an external terminal, run `claude` in your IDE project's directory:

```bash theme={null}
claude
```

Then run `/ide` and select your IDE:

```text theme={null}
/ide
```

When the connection succeeds, Claude Code confirms with a message like `Connected to IntelliJ IDEA.`

## Configuration

### Claude Code settings

Configure IDE integration through Claude Code's settings:

1. Run `claude`
2. Enter the `/config` command
3. Set **Diff tool** to `auto` to show diffs in the IDE, or `terminal` to keep them in the terminal

The **Diff tool** entry appears in `/config` only when Claude Code is connected to the IDE, so run `claude` from the JetBrains terminal or run [`/ide`](/docs/en/commands) first from an external terminal. See [`diffTool`](/docs/en/settings-reference#difftool) for the underlying setting.

### Plugin settings

Configure the Claude Code plugin by going to **Settings → Tools → Claude Code \[Beta]**:

#### General settings

* **Claude command**: specify a custom command to run Claude, for example `claude`, `/usr/local/bin/claude`, or `npx @anthropic-ai/claude-code`
* **Suppress notification for when Claude Command is not found**: skip notifications about not finding the Claude command
* **Enable using Option+Enter for multi-line prompts**: on macOS only. If the Option key is captured unexpectedly, turn off this setting and clear the **Use Option as Meta key** checkbox in **Settings > Tools > Terminal**. Requires a terminal restart.
* **Enable automatic updates**: automatically check for and install plugin updates, applied on restart

> [!TIP]
>
> For WSL users: Set `wsl -d Ubuntu -- bash -lic "claude"` as your Claude command (replace `Ubuntu` with your WSL distribution name)

#### ESC key configuration

If the ESC key doesn't interrupt Claude Code operations in JetBrains terminals:

1. Go to **Settings → Tools → Terminal**
2. Either:
   * Uncheck "Move focus to the editor with Escape", or
   * Click "Configure terminal keybindings" and delete the "Switch focus to Editor" shortcut
3. Apply the changes

This allows the ESC key to properly interrupt Claude Code operations.

## Special configurations

### Remote development

> [!WARNING]
>
> When using JetBrains Remote Development, you must install the plugin on the remote host via **Settings → Plugin (Host)**, not on your local client machine.

### WSL configuration

If you're using Claude Code on WSL2 with a JetBrains IDE and see "No available IDEs detected", the cause is usually WSL2's NAT networking or Windows Firewall blocking the connection between WSL2 and the IDE running on the Windows host. WSL1 uses the host's network directly and isn't affected.

#### Allow WSL2 traffic through Windows Firewall

This is the recommended fix because it keeps your existing WSL2 networking mode.

**1. Find your WSL2 IP address**

From inside your WSL shell, run:

```bash theme={null}
hostname -I
```

Note your subnet: take the first two segments of the address and follow them with `.0.0/16`. For example, if the address is `172.21.123.45`, your subnet is `172.21.0.0/16`.

**2. Create a firewall rule**

Open PowerShell as Administrator and run the following, adjusting the IP range to match your subnet:

```powershell theme={null}
New-NetFirewallRule -DisplayName "Allow WSL2 Internal Traffic" -Direction Inbound -Protocol TCP -Action Allow -RemoteAddress 172.21.0.0/16 -LocalAddress 172.21.0.0/16
```

**3. Restart your IDE and Claude Code**

Close and reopen both so the new rule takes effect.

#### Switch WSL2 to mirrored networking

Mirrored networking requires Windows 11 22H2 or later. If you're on Windows 10, use the firewall rule above instead.

Add this to `.wslconfig` in your Windows user directory:

```ini theme={null}
[wsl2]
networkingMode=mirrored
```

Then restart WSL with `wsl --shutdown` from PowerShell.

## Troubleshooting

### Plugin not working

If the plugin is installed but Claude Code features don't appear in your IDE:

* Ensure you're running Claude Code from the project root directory
* Check that the JetBrains plugin is enabled in the IDE settings
* Completely restart the IDE (you may need to do this multiple times)
* For Remote Development, ensure the plugin is installed in the remote host

### IDE not detected

If the `/ide` command shows "No available IDEs detected":

* Verify the plugin is installed and enabled
* Restart the IDE completely
* If you expected an automatic connection without running `/ide`, check that you launched `claude` from the IDE's integrated terminal
* For WSL users, see [WSL configuration](#wsl-configuration) above

### Command not found

If clicking the Claude icon shows "command not found":

1. Verify Claude Code is installed by running `claude --version` in a terminal
2. Configure the Claude command path in plugin settings
3. For WSL users, use the WSL command format mentioned in the configuration section

## Security considerations

When Claude Code runs in a JetBrains IDE in [`acceptEdits` permission mode](/docs/en/permission-modes#auto-approve-file-edits-with-acceptedits-mode), it may be able to modify IDE configuration files that can be automatically executed by your IDE. This may increase the risk of running Claude Code in `acceptEdits` mode and allow bypassing Claude Code's permission prompts for Bash execution.

When running in JetBrains IDEs, consider:

* Using Manual mode for edits, because `acceptEdits` and auto mode both approve most edits inside your working directory without asking, except in [protected paths](/docs/en/permission-modes#protected-paths)
* Taking extra care to ensure Claude is only used with trusted prompts
* Being aware of which files Claude Code has access to modify

For Claude Code installation or login problems outside the IDE, see [Troubleshoot installation and login](/docs/en/troubleshoot-install).

### The built-in IDE MCP server

When the plugin is active, it runs a local MCP server that the CLI connects to automatically. This is how the CLI opens diffs in the IDE's native diff viewer, reads your current selection for `@`-mentions, and lets Claude read inspection diagnostics.

The server is named `ide` and is hidden from `/mcp` because there's nothing to configure. If your organization uses a [`PreToolUse` hook](/docs/en/hooks#pretooluse) to allowlist MCP tools, though, you'll need to know it exists.

**Selection and open-file context.** While connected, the CLI includes your current editor selection and the path of the active file as context on each prompt you send. The transcript shows a `⧉ Selected N lines from <file>` line when this happens.

If you [queue a message while Claude works](/docs/en/interactive-mode#queue-messages-while-claude-works), it keeps the selection you had when you pressed `Enter`, whatever you select afterward.

> [!NOTE]
>
> To exclude a sensitive file such as `.env`, add a [`Read` deny rule](/docs/en/permissions#read-and-edit) for its path. Claude Code applies the rule to the selected text and the open-file notice on a best-effort basis.

**Transport and authentication.** The server listens on an OS-assigned ephemeral port, and the port is not configurable. The transport is unencrypted `ws://`; on loopback, any process that could capture the traffic can also read the token from the lock file, so TLS would not add protection against a local attacker. Each IDE start generates a fresh random auth token, writes it to a lock file at `~/.claude/ide/<port>.lock`, and the CLI must present it as the `X-Claude-Code-Ide-Authorization` header to connect. If `CLAUDE_CONFIG_DIR` is set, the lock file is written to `$CLAUDE_CONFIG_DIR/ide/` instead.

**Tools exposed to the model.** The server hosts several tools, but only one is visible to the model. The rest are internal RPC the CLI uses for its own UI, such as opening diffs and reading selections, and are filtered out before the tool list reaches Claude.

| Tool name (as seen by hooks) | What it does | Read-only |
| - | - | - |
| `mcp__ide__getDiagnostics` | Returns the IDE's inspection diagnostics, the errors and warnings shown in the editor. Each call covers one file: the file Claude specifies, or the file in your active editor if Claude doesn't specify one. | Yes |

The JetBrains plugin does not expose a code-execution tool to the model.

**Listening interface.** Which network interface the server binds to is controlled by **Accept connections from all network interfaces** under **Settings → Tools → Claude Code \[Beta] → Networking (Advanced)**. With the setting disabled, the server listens on `127.0.0.1` only and is not reachable from other hosts. With it enabled, the port is reachable from your local network. The setting exists for cases where the CLI cannot reach the IDE over loopback, such as WSL2 with default NAT networking or a remote-IDE setup; see [WSL configuration](#wsl-configuration) for that scenario.

> [!WARNING]
>
> The **Accept connections from all network interfaces** setting is on by default on Windows, so the port is reachable from your local network. Session traffic and the auth token travel in cleartext when Claude Code connects over the network.
>
> Turn the setting off and restart the IDE unless Claude Code can't reach it over loopback, as with WSL2's default NAT networking. To turn the setting off on WSL2, switch to [mirrored networking](#switch-wsl2-to-mirrored-networking) first.