# Set up Claude Code in a monorepo or large codebase
Source: https://code.claude.com/docs/en/large-codebases

Configure Claude Code for monorepos and large single-tree codebases with nested CLAUDE.md files, sparse worktrees, code intelligence, and per-package skills so Claude stays focused on the code you're working in.

A large codebase can be one repository with millions of lines or a monorepo with many packages. Claude Code works at any size, but as the codebase grows, the defaults tuned for smaller projects can fill the context window with instructions and file reads unrelated to the task, costing tokens and degrading Claude's performance.

This guide shows individual developers and engineering teams how to scope Claude to the part of the codebase a task touches. Each section notes whether a setting is personal to your machine or committed to the repository.

## What this guide covers

The [table below](#settings-on-this-page) lists each setting and what it accomplishes. The [file tree after it](#the-example-monorepo) is the example monorepo every code sample on this page refers to.

### Settings on this page

Each setting below is independent. They layer rather than replace each other, so apply whichever fit your repository. [Choose where to start Claude](#choose-where-to-start-claude) determines where your settings files live, so read it first. [Put it together](#put-it-together) shows all of them combined.

| I want to | Use |
| :- | :- |
| Load only the conventions for the code you touch, instead of one root file covering every subsystem | Per-directory [CLAUDE.md files](#layer-claude-md-files-by-directory) |
| Exclude CLAUDE.md files for packages you never work in | [`claudeMdExcludes`](#exclude-irrelevant-claude-md-files) |
| Block Claude from opening build output, generated code, and vendored dependencies | [`Read` deny rules](#block-reads-of-generated-and-vendored-code) in `permissions.deny` |
| Find a symbol's definition or callers through the language server instead of scanning files | A [code intelligence plugin](#reduce-file-reads-with-code-intelligence) |
| Check out only the directories a task needs when Claude creates a worktree | [`worktree.sparsePaths`](#check-out-only-the-directories-you-need) |
| Read and edit a sibling package or another repository from the same session | [`--add-dir`](#grant-access-across-packages-or-repositories) or `additionalDirectories` |
| Give Claude procedures specific to one area that load only when relevant | Per-directory [skills](#add-per-directory-skills) |
| Replace many per-directory CLAUDE.md files with one set of conventions everyone installs | A [plugin](#centralize-conventions-when-layering-stops-scaling) in an internal marketplace |

> [!TIP]
>
> For workflow techniques that keep context small in any repository, see [Best practices for Claude Code](/docs/en/best-practices). One example is [running exploration in a subagent](/docs/en/best-practices#know-what-subagents-cost) so file reads stay out of the main conversation. To roll out a baseline configuration to every developer in your organization, see [Set up Claude Code for your organization](/docs/en/admin-setup).

### The example monorepo

The examples throughout this page refer to a monorepo with three packages. Where an example uses `packages/api/`, substitute your own subsystem directory such as `src/backend/` or `lib/core/`.

```text theme={null}
monorepo/
  CLAUDE.md                     # root instructions
  packages/
    api/
      CLAUDE.md                 # API-specific instructions
      .claude/skills/
      src/
    web/
      CLAUDE.md                 # frontend-specific instructions
      .claude/skills/
      src/
    shared/
      CLAUDE.md                 # shared library instructions
      src/
```

## Choose where to start Claude

Where you launch `claude` determines which files Claude can read and edit without an additional permission grant, which CLAUDE.md files load into context at startup, and which project settings apply.

| Start from | File access | CLAUDE.md loaded at launch | Use when |
| :- | :- | :- | :- |
| Repository root | Every file | Root only; subdirectory files load on demand | Tasks span multiple packages or subsystems |
| A subdirectory | That subtree only, until you grant more | That directory's and its parent directories' files | Work is scoped to one package or subsystem |

Project settings in `.claude/settings.json` aren't inherited from parent directories the way CLAUDE.md files are. For which directory's `.claude/settings.json` a session reads, see [where Claude Code looks for each file](/docs/en/settings#where-claude-code-looks-for-each-file).

Each section below states whether its settings file belongs at the repository root or in the subdirectory you start from, and whether it is committed or kept local.

## Layer CLAUDE.md files by directory

In a large codebase, a single CLAUDE.md at the repository root tends to either grow to cover every subsystem's conventions, costing context on instructions unrelated to the current task, or stay too generic to be useful. Splitting instructions across per-directory files means Claude loads repository-wide rules plus only the conventions for the code you're working in.

Claude Code loads the [CLAUDE.md](/docs/en/memory) files from your working directory and its parent directories at launch, then loads each subdirectory's file [on demand](/docs/en/memory#how-claude-md-files-load). A root file sets repository-wide rules and each subdirectory adds its own.

A common split is two levels:

* **Root `CLAUDE.md`**: instructions that apply everywhere, such as coding standards and commit conventions
* **Per-subdirectory `CLAUDE.md`**: conventions specific to that area's stack. In a monorepo that's one per package. In a large single tree it's one per subsystem such as `src/db/` or `src/api/`

Commit these files to the repository so teammates inherit them. Each directory's owner typically maintains its file.

To trim a file that is already checked in, run the [`/doctor` checkup](/docs/en/memory#my-claude-md-is-too-large). The root `CLAUDE.md` holds the rules that apply in every package:

```markdown CLAUDE.md theme={null}
Run package scripts from the package directory, not the monorepo root.
Prefix commit subjects with the package name, for example `api: add rate limiting`.
Never edit files under packages/*/generated/. Run `npm run codegen` in the package instead.
```

Each subdirectory's `CLAUDE.md`, here `packages/api/CLAUDE.md`, adds the conventions specific to that area:

```markdown packages/api/CLAUDE.md theme={null}
Copy `.env.example` to `.env` before running anything. Tests and the dev server fail without it.
Write database queries with the Knex query builder. Never put raw SQL strings in route handlers.
Never edit a migration after it has merged. Add a new migration instead.
```

When you start Claude from `packages/api/`, it loads both `packages/api/CLAUDE.md` and the root `CLAUDE.md`. Claude sees the local instructions alongside the repository-wide rules, with no instructions from `packages/web/` in context. The same holds for any subdirectory in a non-monorepo tree. To confirm which files loaded, run [`/context all`](/docs/en/commands#all-commands) and check the list under **Memory files**.

A few ways to keep the files current as the codebase and models change:

* **Review in pull requests**: treat CLAUDE.md edits like any other documentation change so conventions track the code
* **Revisit after major model releases**: instructions that worked around an older model's limitation may become overhead once a newer model handles the case on its own. For example, a rule that forces single-file refactors can be deleted once the limitation is gone
* **Add a Stop hook that proposes updates**: a [`Stop` hook](/docs/en/hooks#stop) receives the path to the session transcript when Claude finishes responding, so a script can review the session and propose CLAUDE.md updates while the gap it exposed is fresh

For more on how CLAUDE.md files load and interact, see [Memory and project instructions](/docs/en/memory).

### Choose between per-directory CLAUDE.md and path-scoped rules

Per-directory `CLAUDE.md` files and [path-scoped rules](/docs/en/memory#path-specific-rules) under `.claude/rules/` both let you target instructions to part of the tree. They differ in where the file lives and when it loads.

| Approach | File location | Loads when | Use when |
| :- | :- | :- | :- |
| Per-directory `CLAUDE.md` | Inside the directory, alongside its code | At launch when started from that directory, or on demand | Directory owners maintain their own conventions; instructions are versioned with the code |
| Path-scoped rule in `.claude/rules/` | Central `.claude/` at the repo root | [On demand](/docs/en/memory#path-specific-rules), such as when Claude uses the Read, Write, or Edit tool on a file matching the rule's `paths:` glob | You want all conventions in one place, or the same rule applies to many scattered paths |

For a comparison that also covers skills, see [Compare similar features](/docs/en/features-overview#compare-similar-features).

### Exclude irrelevant CLAUDE.md files

When you start Claude from the repository root, each subdirectory's CLAUDE.md can [load on demand](/docs/en/memory#how-claude-md-files-load) during the session. The `claudeMdExcludes` setting skips specific files by path or glob pattern so they never load.

Use this for directories you never work in, such as other teams' packages, legacy code, or vendored subtrees. The exclusion list is static, not a per-task switch. To focus on one package today and another tomorrow, [start Claude from that package's directory](#choose-where-to-start-claude) instead of editing exclusions.

If you only want these exclusions for yourself, put the setting in `.claude/settings.local.json`. Claude Code adds that file to your global gitignore when it saves a setting there. Since you are creating it by hand here, add it to your gitignore yourself. Patterns use glob syntax matched against absolute file paths, so start relative-style patterns with `**/` to match anywhere in the tree. The example below excludes a package owned by another team:

```json .claude/settings.local.json theme={null}
{
  "claudeMdExcludes": [
    "**/packages/web/**"
  ]
}
```

This skips every CLAUDE.md and rules file under that package. The root CLAUDE.md and the packages you do work in still load normally.

These patterns cover other common cases:

* `"**/packages/*/CLAUDE.md"`: excludes every package's CLAUDE.md while keeping the root
* `"**/packages/legacy-*/**"`: excludes every package whose name matches the glob, including rules
* `"/home/user/monorepo/legacy/CLAUDE.md"`: excludes one specific file by absolute path

You can set `claudeMdExcludes` at any [settings scope](/docs/en/settings#where-settings-live): user, project, local, or managed. Arrays merge across scopes, so a team can set project-level defaults while individuals add local overrides. If your organization deploys a [managed CLAUDE.md file](/docs/en/memory#deploy-organization-wide-claude-md), a pattern that matches it doesn't skip it, whichever scope sets the pattern.

For the full exclusion documentation, see [Exclude specific CLAUDE.md files](/docs/en/memory#exclude-specific-claude-md-files).

## Reduce what Claude reads

Instructions are only part of what ends up in Claude's context. File reads are another cost that grows with the codebase. The settings below block reads of irrelevant paths and replace exhaustive file scans with language-server lookups.

### Block reads of generated and vendored code

Claude's content searches respect `.gitignore` by default, so paths already listed there, such as `node_modules/`, `dist/`, and `build/`, stay out of search results.

For paths that are checked in, such as a vendored SDK or committed generated code, add `Read` deny rules in `permissions.deny` to block Claude from opening those files.

The deny rules can cover everyone working in the repository, only you, or every session on the machine, depending on which settings file you put them in:

* **Everyone working in the repository**: commit the rules to `.claude/settings.json`, at the repository root if you start Claude there, or in each package's `.claude/` if you start from subdirectories. Like other project settings on this page, that file isn't inherited from parent directories.
* **Yourself only**: use `.claude/settings.local.json` at the repository root. It loads in every CLI session inside the repository regardless of starting directory, except in the cases where Claude Code [doesn't use the repository root](/docs/en/settings#where-claude-code-looks-for-each-file), such as on Windows.

  Relative patterns like the example's `Read(./**/vendor/**/*)` still [anchor at the session's current working directory](/docs/en/permissions#read-and-edit) rather than the repository root. If you start sessions from subdirectories, write the rules in this file as `//`-absolute paths, such as `Read(//absolute/path/to/repo/**/vendor/**/*)`.
* **Everyone, enforced in every session**: set the rules in [managed settings](/docs/en/managed-settings), which user and project settings cannot override.

The example below blocks build artifacts and a vendored SDK. Its directory patterns end with `/**/*` rather than `/**` so that each rule covers everything inside the directory but not the directory itself. Claude can then still list those directories or change into them, for example with `ls dist` or `cd build`.

```json .claude/settings.json theme={null}
{
  "permissions": {
    "deny": [
      "Read(./**/dist/**/*)",
      "Read(./**/build/**/*)",
      "Read(./**/*.generated.*)",
      "Read(./**/vendor/**/*)"
    ]
  }
}
```

Deny rules cover Claude's built-in file tools. In Bash, they [can cover](/docs/en/permissions#what-read-and-edit-rules-cover) file commands Claude Code recognizes, such as `cat` and `head`, when a denied path appears as an argument, and the target of a [redirection](/docs/en/permissions#redirections) such as `< file`.

Claude Code also makes a best-effort attempt to exclude denied paths from the results of the built-in Grep and Glob tools. A Bash search such as `grep -r` or `find` over a directory that contains denied files includes them in its output. For the full pattern syntax, see [Read and Edit permission rules](/docs/en/permissions#read-and-edit).

### Reduce file reads with code intelligence

In a large codebase, finding where a symbol is defined or used can cost many file reads and grep calls. [Code intelligence plugins](/docs/en/plugins/code-intelligence) connect Claude to a language server so it can jump to definitions, find references, and surface type errors directly instead of scanning the tree.

The official marketplace has plugins for TypeScript, Python, Go, Rust, and other common languages. In the VS Code extension or the desktop app, install one by following [Install a plugin](/docs/en/plugins/install#install-a-plugin). In a terminal, start Claude Code by running `claude`, then enter this at its prompt to install the TypeScript plugin:

```shell theme={null}
/plugin install typescript-lsp@claude-plugins-official
```

To fix an install error, search for its message in [Troubleshoot plugins](/docs/en/plugins/troubleshooting).

To turn a plugin on for everyone in the repository, add it to the [`enabledPlugins` project setting](/docs/en/settings-reference#enabledplugins). Each person still [installs it](/docs/en/plugins/loading#enabled-in-project-settings-but-not-installed).

Code intelligence plugins require the language's language server binary on each developer's machine. See [which binary each language requires](/docs/en/plugins/code-intelligence). Installing from the official marketplace requires network access to GitHub, where the marketplace is hosted. On a restricted network, [add the marketplace from an internal Git host or local path](/docs/en/plugins/install#add-a-marketplace) instead.

This pairs well with `claudeMdExcludes` and the `Read` deny rules above. Those keep irrelevant content out of context, and code intelligence keeps Claude from reading through what remains to locate a definition.

## Scope worktrees and file access

These settings control what's on disk in worktrees and which directories Claude can read and write beyond your starting point.

### Check out only the directories you need

The `--worktree` flag starts a session in a new git worktree so changes stay isolated from your main checkout. By default it checks out the entire repository. In a large repository, the `worktree.sparsePaths` setting uses git sparse-checkout to write the listed directories plus root-level files to disk, so worktrees start faster and use less space.

If everyone working in this directory needs the same paths, commit the setting to `.claude/settings.json`. To add paths for yourself, use `.claude/settings.local.json`: the lists merge across scopes, so a local file can add paths to the committed list but not remove them.

The JSON examples on this page show one setting at a time. If your `.claude/settings.json` already contains other keys, such as the `permissions.deny` rules above, add the `worktree` key alongside them rather than replacing the file. [Put it together](#put-it-together) shows the combined result.

The example below shows the committed file:

```json .claude/settings.json theme={null}
{
  "worktree": {
    "sparsePaths": [
      ".claude",
      "packages/api",
      "packages/shared"
    ]
  }
}
```

When Claude creates a worktree, it checks out `.claude/`, `packages/api/`, and `packages/shared/` instead of the full tree. Paths in `sparsePaths` are relative to the repository root.

This is particularly useful for [subagent worktree isolation](/docs/en/worktrees#isolate-subagents-with-worktrees). Subagents are parallel Claude instances spawned for subtasks, and each one that runs in a worktree gets a lightweight checkout instead of the full tree. All worktrees in a session share the same `sparsePaths`, so if one subagent needs `packages/api/` and another needs `packages/web/`, list both.

List directories in `sparsePaths`, not individual files. Root-level files like `package.json`, `tsconfig.base.json`, and lock files are always checked out alongside the directories you list. Root-level directories are not, so include `.claude` in the list if you want the repository root's `.claude/settings.json` or `.claude/rules/` available inside the worktree. For project skills, agents, and commands, see [What worktrees share with the main checkout](/docs/en/worktrees#what-worktrees-share-with-the-main-checkout).

> [!NOTE]
>
> Sparse checkout requires git to enable `extensions.worktreeConfig` in the repository's shared `.git/config` while a sparse worktree exists. Claude Code removes that entry after the last worktree is removed, but only if Claude Code added it.

To avoid duplicating large directories like `node_modules` across worktrees, pair `sparsePaths` with `symlinkDirectories` in the same `.claude/settings.json`:

```json .claude/settings.json theme={null}
{
  "worktree": {
    "sparsePaths": [
      ".claude",
      "packages/api",
      "packages/shared"
    ],
    "symlinkDirectories": [
      "node_modules"
    ]
  }
}
```

This creates a symlink from each worktree's `node_modules/` back to the main repository's copy rather than duplicating it on disk.

> [!NOTE]
>
> The `sparsePaths` and `symlinkDirectories` settings are read from your starting directory before the worktree is created. After creation, the session's working directory is the worktree root, not the subdirectory you launched from. Project settings inside the worktree therefore load from the worktree root's `.claude/settings.json`, the checked-out copy of the repository root's file. Put any other settings you need inside worktrees, such as permission rules or hooks, in the repository root's `.claude/settings.json`.

For the full worktree settings reference, see [Worktree settings](/docs/en/settings-reference#worktree).

### Grant access across packages or repositories

This section applies when you start Claude from a subdirectory, or when a task spans multiple checkouts. If you start from the repository root in a single large tree, Claude already has access to every file and you can skip this.

When you start Claude from `packages/api/`, it can read and write files within that directory. If a task requires changes across packages, such as updating a shared type that both `api` and `web` import, you need to grant access to the sibling directory. The same mechanism grants access to a separately checked-out repository.

The `additionalDirectories` setting in `.claude/settings.json` gives Claude access to directories outside the working directory. The example below grants access to two sibling packages:

```json packages/api/.claude/settings.json theme={null}
{
  "permissions": {
    "additionalDirectories": [
      "../shared",
      "../web"
    ]
  }
}
```

Relative paths resolve against the directory you start Claude from. With this configuration, Claude can read and edit files in `packages/shared/` and `packages/web/` while working from `packages/api/`.

You can also grant access at runtime without editing settings by passing `--add-dir` when you start Claude:

```bash theme={null}
claude --add-dir ../shared
```

However you add a directory, Claude can read and edit files in it. Whether the directory's CLAUDE.md, `.claude/rules/` files, and skills also load depends on how you added it:

| Added with | Loads CLAUDE.md and rules | Loads skills |
| :- | :- | :- |
| `additionalDirectories` setting | No | [When you set it in `.claude/settings.local.json`](/docs/en/permissions#load-skills-from-a-listed-directory), in v2.1.349 or later |
| `--add-dir` flag or `/add-dir` command | Only with the environment variable below | Yes |

To load CLAUDE.md and rules files from a directory added with `--add-dir` or `/add-dir`, set the `CLAUDE_CODE_ADDITIONAL_DIRECTORIES_CLAUDE_MD` environment variable:

```bash theme={null}
CLAUDE_CODE_ADDITIONAL_DIRECTORIES_CLAUDE_MD=1 claude --add-dir ../shared
```

The environment variable has no effect on directories listed in the `additionalDirectories` setting. See [Load from additional directories](/docs/en/memory#load-from-additional-directories) for details.

For sibling directories that everyone in this area needs, commit `additionalDirectories` to `.claude/settings.json`. For a personal selection or one-off access, use `.claude/settings.local.json` or pass `--add-dir` at launch.

## Add per-directory skills

Any subdirectory can define [skills](/docs/en/skills) scoped to its own stack. A skill loads on demand when Claude determines it's relevant.

Skills live under `.claude/skills/` inside the directory. Commit them alongside that area's code so anyone who clones the repository gets them. In a monorepo this can be one set of skills per package. In a large single-tree codebase it's one set per subsystem such as `src/db/.claude/skills/`.

Create a skill directory inside the subdirectory:

```bash theme={null}
mkdir -p packages/api/.claude/skills/api-testing
```

Then write `SKILL.md` inside that directory, here `packages/api/.claude/skills/api-testing/SKILL.md`. This example teaches Claude the API package's testing patterns:

```markdown packages/api/.claude/skills/api-testing/SKILL.md theme={null}
---
name: api-testing
description: Testing patterns for the API package. Use when writing or modifying tests in packages/api/.
---

## Test structure

Tests are in `src/__tests__/` mirroring the `src/` directory structure.
Each route file has a corresponding `.test.ts` file.

## Running tests

- All tests: `npm test`
- Single file: `npm test -- src/__tests__/routes/users.test.ts`
- Watch mode: `npm test -- --watch`

## Test utilities

- `src/__tests__/helpers/db.ts`: provides `setupTestDb()` and `teardownTestDb()` for database tests
- `src/__tests__/helpers/auth.ts`: provides `createTestUser()` and `getAuthToken()` for authenticated endpoints

## Patterns

- Use `supertest` for HTTP assertions, not raw fetch
- Always wrap database tests in a transaction that rolls back
- Mock external services in `src/__tests__/mocks/`
```

A different subdirectory holds different skills the same way: `packages/web/.claude/skills/component-patterns/` describes the frontend's component conventions. When Claude works on a file in `packages/api/`, it [can load](/docs/en/skills#discovery-from-parent-and-nested-directories) the api-testing skill. When it works on a file in `packages/web/`, it can load the component-patterns skill.

You can also scope a skill by file pattern instead of by placement. The [`paths` frontmatter field](/docs/en/skills#frontmatter-reference) takes glob patterns, and Claude loads the skill automatically when it works with matching files. Use this for a skill that lives in the repository root's `.claude/skills/` but applies only to certain files, such as a database-migration skill scoped to `**/migrations/**`.

For more on creating and organizing skills, see [Skills](/docs/en/skills).

### Keep skills discoverable

With skills spread across many directories, the list Claude chooses from can grow large. Claude picks a skill by reading every discovered skill's name and description, and only the chosen skill's full content loads into context. This section covers how to keep that list small.

Which skills are in scope depends on where you start Claude:

* **From a subdirectory such as `packages/api/`**: skills from that directory, every parent up to the repository root, and the user and enterprise levels
* **From the repository root**: root skills, plus skills from subdirectories Claude touches during the session, which can accumulate into the hundreds
* **After adding a sibling with [`--add-dir`](#grant-access-across-packages-or-repositories)**: that sibling's skills load too

Names always load, but [when there are many, some skills lose their descriptions entirely](/docs/en/skills#skill-descriptions-are-cut-short), which can strip the keywords Claude uses to decide whether a skill applies. Keep descriptions short and lead with words a request would contain, like "writing or modifying tests in `packages/api/`".

For skills that many directories share, such as PR conventions or a deploy checklist, place them in the repository root's `.claude/skills/` so they load from any starting directory. When shared skills need their own version history or must work across repositories, package them as a [plugin](/docs/en/plugins/overview) instead. Plugin skills use a `plugin-name:skill-name` namespace, so they never collide with per-directory skills. A platform team can version and update them in one place.

To find which skills go unused, enable the OpenTelemetry [logs exporter](/docs/en/monitoring-usage) and set `OTEL_LOG_TOOL_DETAILS=1` so skill names are recorded verbatim instead of redacted. The [`skill_activated` event](/docs/en/monitoring-usage#skill-activated-event) records every invocation in its `skill.name` attribute, and `invocation_trigger` records whether a command, Claude, or a nested skill invoked it, which tells you what to consolidate or retire.

## Centralize conventions when layering stops scaling

Per-directory CLAUDE.md files can become hard to govern as the codebase grows. Conventions drift, files go stale, and no one owns the root. Solving that typically falls to the team that maintains the repository's Claude Code setup rather than to each developer working in their own area.

Move conventions and reference content out of always-loaded CLAUDE.md and into mechanisms that load on demand:

* [Skills](/docs/en/skills): reference material Claude loads only when relevant to the task
* [Plugins](/docs/en/plugins/overview): versioned bundles of skills, hooks, and commands that a platform team owns centrally and can [install for everyone through managed settings](/docs/en/plugins/org#pre-install-and-require-plugins)
* [MCP servers](/docs/en/mcp): if your organization already runs a code search or RAG index over the repository, expose it as an MCP tool so Claude queries it instead of reading files directly

See [server-managed or endpoint-managed settings](/docs/en/server-managed-settings#choose-between-server-managed-and-endpoint-managed-settings) for how platform teams can enforce these centrally.

### Recommend the right plugin at session start

Once conventions live in plugins, a teammate starting Claude in an unfamiliar part of the tree has no signal about which plugin that area's owners maintain. A [`SessionStart` hook](/docs/en/hooks#sessionstart) can close that gap, since Claude Code adds plain text the hook prints to stdout to Claude's context before the first prompt.

For example, you can write a script that reads the launch directory from the [hook input](/docs/en/hooks#common-input-fields), looks it up in a path-to-plugin map committed to the repository, and prints the recommendation for Claude to relay in its first reply. See [Automate actions with hooks](/docs/en/hooks-guide) to write and register the hook.

## Put it together

The combined configuration below uses the monorepo layout. The same files work for any subdirectory in a large single tree. Each subdirectory's `.claude/settings.json` must be self-contained rather than layered on a root file.

The example commits `worktree`, `additionalDirectories`, and the `Read` deny rules in `.claude/settings.json` so every developer in `packages/api/` gets the same sibling access, sparse paths, and exclusions. The file below is the committed per-area settings for `packages/api/`:

```json packages/api/.claude/settings.json theme={null}
{
  "worktree": {
    "sparsePaths": [
      ".claude",
      "packages/api",
      "packages/shared"
    ],
    "symlinkDirectories": [
      "node_modules"
    ]
  },
  "permissions": {
    "additionalDirectories": [
      "../shared"
    ],
    "deny": [
      "Read(./**/dist/**/*)",
      "Read(./**/build/**/*)"
    ]
  }
}
```

Because this session starts from `packages/api/`, sibling packages' CLAUDE.md files are already out of scope, so `claudeMdExcludes` is not needed here. Add it to the repository root's `.claude/settings.local.json` instead if you also start sessions from the root.

The `additionalDirectories` entry applies when you start Claude from `packages/api/` directly. Inside a worktree created from this session, the working directory is the worktree root, so this settings file does not load. The sibling packages are already reachable inside the worktree without it, but the deny rules need a second copy in the repository root's `.claude/settings.json` so worktree sessions pick them up, as the [worktree settings note](#check-out-only-the-directories-you-need) describes:

```json .claude/settings.json theme={null}
{
  "permissions": {
    "deny": [
      "Read(./**/dist/**/*)",
      "Read(./**/build/**/*)"
    ]
  }
}
```

After setup, the repository has this layout:

```text theme={null}
monorepo/
  CLAUDE.md
  .claude/settings.json                           # deny rules for worktree sessions
  packages/
    api/
      CLAUDE.md
      .claude/settings.json                       # worktree, additionalDirectories, deny rules
      .claude/skills/api-testing/SKILL.md
    web/
      CLAUDE.md
      .claude/skills/component-patterns/SKILL.md
    shared/
      CLAUDE.md
```

With this setup, starting Claude from `packages/api/`:

* Loads the root CLAUDE.md and `packages/api/CLAUDE.md`, skips `packages/web/CLAUDE.md`
* Can read and edit files in `packages/api/` and `packages/shared/`
* Skips reads of build output under `dist/` and `build/` in `packages/api/`
* Has the api-testing skill available on demand
* Creates worktrees containing `.claude/`, `packages/api/`, `packages/shared/`, and root-level files, with the deny rules applied across the worktree from the root settings file

## Scope and plan changes that span packages

The configuration above controls what Claude sees. When a single change touches several packages, such as updating a shared type along with every call site that uses it, how you scope and sequence the task also affects the result.

Two techniques help keep a cross-package change consistent:

* **Give Claude the whole change in one session**: handing over the shared edit and its call sites together keeps the decisions behind each edit consistent, rather than re-deriving them per package
* **Plan before editing**: plan first in [plan mode](/docs/en/permission-modes#analyze-before-you-edit-with-plan-mode), and Claude writes the plan to a file. A long cross-package session [compacts its context](/docs/en/context-window#what-survives-compaction) as it goes. Claude Code re-injects the plan file after each compaction, so the plan survives where conversation history may not

## Next steps

Once this configuration is in place, you can refine it:

* Use [hooks](/docs/en/hooks-guide) to run per-directory linters or type-checkers after Claude edits files
* Review [Manage costs effectively](/docs/en/costs) to understand how codebase size affects token usage and how to set spend limits before a wider rollout
* Read [How Claude Code works in large codebases](https://claude.com/blog/how-claude-code-works-in-large-codebases-best-practices-and-where-to-start) on the Claude blog for organizational rollout patterns and ownership models that sit above the per-repository configuration on this page