# Connect Claude Code to tools via MCP
Source: https://code.claude.com/docs/en/mcp

Learn how to connect Claude Code to your tools with the Model Context Protocol.

Claude Code can connect to hundreds of external tools and data sources through the [Model Context Protocol (MCP)](https://modelcontextprotocol.io/introduction), an open source standard for AI-tool integrations. MCP servers give Claude Code access to your tools, databases, and APIs.

Connect a server when you find yourself copying data into chat from another tool, like an issue tracker or a monitoring dashboard. Once connected, Claude can read and act on that system directly instead of working from what you paste.

If you're connecting your first server, start with the [MCP quickstart](/docs/en/mcp-quickstart) for a step-by-step walkthrough. This page is the full reference.

## What you can do with MCP

With MCP servers connected, you can ask Claude Code to:

* **Implement features from issue trackers**: "Add the feature described in JIRA issue ENG-4521 and create a PR on GitHub."
* **Analyze monitoring data**: "Check Sentry and Statsig to check the usage of the feature described in ENG-4521."
* **Query databases**: "Find emails of 10 random users who used feature ENG-4521, based on our PostgreSQL database."
* **Integrate designs**: "Update our standard email template based on the new Figma designs that were posted in Slack"
* **Automate workflows**: "Create Gmail drafts inviting these 10 users to a feedback session about the new feature."
* **React to external events**: an MCP server can also act as a [channel](/docs/en/channels) that pushes messages into your session, so Claude reacts to Telegram messages, Discord chats, or webhook events while you're away.

## Find and build MCP servers

Browse reviewed connectors in the [Anthropic Directory](https://claude.ai/directory). Directory connectors use the same MCP infrastructure as Claude Code, so you can add any remote server listed there with `claude mcp add`.

> [!WARNING]
>
> Verify you trust each server before connecting it. Servers that fetch external content can expose you to [prompt injection risk](/docs/en/security#protect-against-prompt-injection).

To build your own server, see the [MCP server guide](https://modelcontextprotocol.io/docs/develop/build-server) for protocol fundamentals and the [Claude connector building docs](https://claude.com/docs/connectors/building) for authentication, testing, and Directory submission.

You can also have Claude scaffold a server for you with the official [`mcp-server-dev` plugin](https://github.com/anthropics/claude-plugins-official/tree/main/plugins/mcp-server-dev).

**1. Install the plugin**

To install in the VS Code extension or desktop app, follow [Install a plugin](/docs/en/plugins/install#install-a-plugin).

In a terminal, run `claude`, then paste this command at the Claude Code prompt:

```
/plugin install mcp-server-dev@claude-plugins-official
```

In the panel that opens, select **Install for you (user scope)** to install for all your projects. The install is done when you see `Plugin is now active.`

To fix an install error, search for its message in [Troubleshoot plugins](/docs/en/plugins/troubleshooting).

**2. Run the build skill**

To start building your server, run the plugin's build skill at the Claude Code prompt:

```
/mcp-server-dev:build-mcp-server
```

Claude asks about your use case and scaffolds a remote HTTP or local stdio server.

## Installing MCP servers

MCP servers can be configured in several ways depending on your needs:

### Option 1: Add a remote HTTP server

HTTP servers are the recommended option for connecting to remote MCP servers. This is the most widely supported transport for cloud-based services.

```bash theme={null}
# Basic syntax
claude mcp add --transport http <name> <url>

# Real example: Connect to Notion
claude mcp add --transport http notion https://mcp.notion.com/mcp

# Example with Bearer token
claude mcp add --transport http secure-api https://api.example.com/mcp \
  --header "Authorization: Bearer your-token"
```

When configuring MCP servers via JSON in `.mcp.json`, `~/.claude.json`, or `claude mcp add-json`, the `type` field accepts `streamable-http` as an alias for `http`. The MCP specification uses the name `streamable-http` for this transport, so configurations copied from server documentation work without modification.

A JSON entry that has a `url` but no `type` is a configuration error, because Claude Code reads an entry with no `type` as a stdio server. Claude Code skips that server and reports `MCP server "<name>" has a "url" but no "type"; add "type": "http" (or "sse" / "ws") to this entry`.

Only an SDK host application, such as an [Agent SDK](/docs/en/agent-sdk/mcp) application or the [desktop app](/docs/en/desktop), can register an in-process `"type": "sdk"` server. Claude Code skips a `"type": "sdk"` entry in `.mcp.json`, `~/.claude.json`, or settings and reports `Skipped — MCP server "<name>" declares type "sdk", which only an SDK host application can register`.

> [!NOTE]
>
> In `--output-format stream-json` runs, Claude Code also reports a skipped `--mcp-config` entry in the `system/init` event's [`mcp_server_errors` field](/docs/en/headless#stream-responses), so scripts can detect that the server never loaded.

### Option 2: Add a remote SSE server

> [!WARNING]
>
> The SSE (Server-Sent Events) transport is deprecated. Use HTTP servers instead, where available.

Some services still expose only an SSE endpoint. Add these with the same `claude mcp add --transport http <name> <url>` command as [an HTTP server](#option-1-add-a-remote-http-server). Claude Code tries the HTTP transport first and switches to SSE when the server doesn't accept it. The automatic switch requires Claude Code v2.1.265 or later.

On an earlier version, or to connect over SSE directly, pass `--transport sse` instead:

```bash theme={null}
# Basic syntax
claude mcp add --transport sse <name> <url>

# Example with authentication header
claude mcp add --transport sse private-api https://api.company.com/sse \
  --header "X-API-Key: your-key-here"
```

### Option 3: Add a local stdio server

Stdio servers run as local processes on your machine. They're ideal for tools that need direct system access or custom scripts.

Claude Code sets [`CLAUDE_PROJECT_DIR`](/docs/en/hooks#reference-scripts-by-path) in the spawned server's environment. To resolve paths without depending on the working directory, read it from inside your server process, for example `process.env.CLAUDE_PROJECT_DIR` in Node or `os.environ["CLAUDE_PROJECT_DIR"]` in Python.

This variable is set in the server's environment, not in Claude Code's own environment, so referencing it via `${VAR}` expansion in the `command` or `args` of a project-scoped `.mcp.json` entry or a local- or user-scoped server entry in `~/.claude.json` requires a default such as `${CLAUDE_PROJECT_DIR:-.}`. Plugin-provided MCP configurations substitute `${CLAUDE_PROJECT_DIR}` directly and don't need the default.

```bash theme={null}
# Basic syntax
claude mcp add [options] <name> -- <command> [args...]

# Real example: Add Airtable server
claude mcp add --env AIRTABLE_API_KEY=YOUR_KEY --transport stdio airtable \
  -- npx -y airtable-mcp-server
```

> [!NOTE]
>
> For stdio servers, the `--` (double dash) separates Claude's own options, such as `--transport`, `--env`, and `--scope`, from the command and arguments that run the server. Everything after `--` is passed to the server untouched.
>
> For example:
>
> * `claude mcp add --transport stdio myserver -- npx <MCP_SERVER_PACKAGE>` → runs `npx <MCP_SERVER_PACKAGE>`
> * `claude mcp add --env KEY=value --transport stdio myserver -- python server.py --port 8080` → runs `python server.py --port 8080` with `KEY=value` in environment
>
> Without `--`, Claude Code would try to parse the server's flags, like `--port` above, as its own options.
>
> `--env` accepts multiple `KEY=value` pairs. If the server name comes directly after `--env`, the CLI reads the name as another pair and rejects it, so place at least one other option, such as `--transport stdio`, between `--env` and the server name.

#### How Claude Code stops a stdio server

When Claude Code disconnects a stdio server, for example when your session ends, it signals the server process and waits briefly for it to exit before forcing it to stop. If your server saves state or removes lock files at shutdown, handle the signal for your platform and finish within that time:

* **On macOS and Linux**: Claude Code sends `SIGINT`, then `SIGTERM` if the process is still running 100 milliseconds later, then `SIGKILL` after a further 400 milliseconds.
* **On Windows**: Claude Code closes the server's stdin, then ends the server's process tree if the process is still running 300 milliseconds later.

### Option 4: Add a remote WebSocket server

WebSocket servers hold a persistent bidirectional connection. Use HTTP instead if you need OAuth, the `claude mcp add --transport` flag, or [MCP events](#mcp-events).

Configure WebSocket servers in `.mcp.json` or with `claude mcp add-json`:

```bash theme={null}
claude mcp add-json socket-server \
  '{"type":"ws","url":"wss://mcp.example.com/socket","headers":{"Authorization":"Bearer YOUR_TOKEN"}}'
```

Authentication is header-only, so pass a static token in `headers` or generate one at connect time with [`headersHelper`](#use-dynamic-headers-for-custom-authentication).

### Add a server from setup instructions written for another client

MCP servers aren't specific to Claude Code, so a server's setup instructions may be written for Claude Desktop, Cursor, or another MCP client and give no `claude mcp add` command. To add the server, look in those instructions for a URL, a launch command, or a JSON block:

* **A URL** such as `https://mcp.example.com/mcp`: the server is remote.
* **A launch command** such as `npx -y <MCP_SERVER_PACKAGE>`: the server runs on your machine.
* **An `mcpServers` JSON block**: configuration written for another client's settings file.

Each is one of the inputs the four options in [Installing MCP servers](#installing-mcp-servers) take. Find the shape you have below to turn it into the command Claude Code accepts. Each command writes to [local scope](#local-scope) unless you add `--scope project` or `--scope user`.

#### Add a server from a URL

A URL means the server is remote. For an `https://` endpoint, add it with `--transport http`, or follow [Option 2](#option-2-add-a-remote-sse-server) when the instructions say the endpoint uses SSE. For a `wss://` endpoint, use [Option 4](#option-4-add-a-remote-websocket-server) instead, since `--transport` doesn't accept `ws`:

```bash theme={null}
claude mcp add --transport http example https://mcp.example.com/mcp
```

If the instructions also give an API key or token header, pass it with `--header` as shown in [Option 1](#option-1-add-a-remote-http-server).

#### Add a server from an `npx`, `uvx`, or binary command

A launch command means the server runs as a local stdio process. Put the whole command after `--`, so Claude Code passes flags such as `-y` to the command that starts the server instead of reading them as its own options. Pass any environment variables the instructions ask for with `--env`, after the server name and before `--`:

```bash theme={null}
claude mcp add <name> --env <KEY>=<value> -- npx -y <MCP_SERVER_PACKAGE>
```

[Option 3](#option-3-add-a-local-stdio-server) covers the `--` separator in full.

#### Add a server from an `mcpServers` JSON block

An `mcpServers` block written for another MCP client, such as Claude Desktop, uses the wrapper key and entry shape Claude Code reads. Pass `claude mcp add-json` the object inside `mcpServers`, not the wrapper. Two entries need a repair first:

* **A `url` with no `type`**: add `"type": "http"`, `"type": "sse"`, or `"type": "ws"` to match the endpoint. Claude Code reads an entry with no `type` as a stdio server, so a `url` entry without a `type` fails.
* **A key with characters other than letters, numbers, hyphens, and underscores**: pick a server name that uses only those characters. Otherwise the key is the server name.

For example, this block:

```json theme={null}
{
  "mcpServers": {
    "example": {
      "command": "npx",
      "args": ["-y", "<MCP_SERVER_PACKAGE>"]
    }
  }
}
```

becomes this command:

```bash theme={null}
claude mcp add-json example '{"command":"npx","args":["-y","<MCP_SERVER_PACKAGE>"]}'
```

[Add MCP servers from JSON configuration](#add-mcp-servers-from-json-configuration) covers shell escaping and the `--scope` flag for `add-json`. To share the server with your team instead, add `--scope project`, or add the entry under `mcpServers` in `.mcp.json` at your project root and commit it. [Project scope](#project-scope) covers how Claude Code loads and approves that file.

Each `claude mcp add` and `claude mcp add-json` command prints an `Added ...` line on success. To check that Claude Code connected, run `claude mcp get <name>`; [Server status](#server-status) covers the statuses it shows and the approval step for `.mcp.json` servers.

### Managing your servers

Once configured, you can manage your MCP servers with these commands:

```bash theme={null}
# List all configured servers
claude mcp list

# Get details for a specific server
claude mcp get notion

# Remove a server
claude mcp remove notion

# (within Claude Code) Check server status
/mcp
```

When you remove a remote server, Claude Code also deletes the OAuth tokens and client registration it stored for that server. Claude Code doesn't revoke the tokens at the authorization server that issued them. To revoke the tokens where the authorization server supports revocation, run [`claude mcp logout <name>`](#authenticate-from-the-command-line) in your shell before `claude mcp remove <name>`.

#### Server status

`claude mcp add` confirms a successful add by printing an `Added ...` line, which means the configuration was written. If the command prints a `was not saved` message instead, see [MCP server was not saved or removed](/docs/en/errors#mcp-server-was-not-saved-or-removed); for a `may not have been saved` message, see [MCP server may not have been saved or removed](/docs/en/errors#mcp-server-may-not-have-been-saved-or-removed).

`claude mcp list` shows a health status next to each server it lists, such as `✔ Connected`, `! Needs authentication`, or `✘ Failed to connect`. A failure status means Claude Code couldn't connect to that server, not that the list command failed.

The following statuses report a configuration decision, so `claude mcp get <name>` prints them without connecting to the server, and `claude mcp list` prints all but `Rejected`:

* ``⏸ Pending approval (run `claude` here and approve when asked)``: a project-scoped server from `.mcp.json` that you haven't approved yet. Run `claude` in your terminal from the project folder and approve the server when asked.
* `Rejected (see disabledMcpjsonServers in settings)`: a `.mcp.json` server that a [`disabledMcpjsonServers`](/docs/en/settings-reference#disabledmcpjsonservers) entry rejects. If you rejected the server when asked, run this command from the project folder to reset your approvals and rejections of the project's servers:
  ```bash theme={null}
  claude mcp reset-project-choices
  ```
  Then run `claude` there and approve the server.
* `⊘ Disabled for this project (re-enable via /mcp)`: a server that the project's [`disabledMcpServers`](#disable-a-server-without-removing-it) list names. Turn the server back on from the `/mcp` panel.
* `✘ Blocked by enterprise managed policy`: a server that one of your organization's policies refuses. A server blocked by an allowlist, a denylist, or another restriction in [managed MCP configuration](/docs/en/managed-mcp#how-restrictions-appear-to-users) is hidden from both commands rather than shown with this status. Ask your administrator which policy blocks the server.

#### Project server approvals and workspace trust

`claude mcp list` and `claude mcp get` read `.mcp.json` approvals only from settings files that aren't checked into the repository until you trust the workspace by running `claude` in it and accepting the workspace trust dialog. A cloned repository can't approve its own servers: [`enableAllProjectMcpServers`](/docs/en/settings-reference#enableallprojectmcpservers) or [`enabledMcpjsonServers`](/docs/en/settings-reference#enabledmcpjsonservers) committed to the project's `.claude/settings.json` is ignored in an untrusted folder, and the server stays at `⏸ Pending approval` instead of being connected and health-checked.

Approvals from these sources still apply in an untrusted folder:

* your user `~/.claude/settings.json`
* managed settings
* settings passed with `--settings`

Claude Code also applies approvals from an untracked `.claude/settings.local.json`, but it runs git to check whether the file is tracked, and it runs that check only in a [trusted folder](/docs/en/permissions#project-allow-rules-and-workspace-trust). In a folder you've never trusted, Claude Code waits for the trust dialog before applying the file's approvals, unless the folder is your own configuration home: your home directory, or a directory whose `.claude` you've set as [`CLAUDE_CONFIG_DIR`](/docs/en/env-vars). Before v2.1.207, Claude Code applied approvals from an untracked `.claude/settings.local.json` even in a folder you'd never trusted.

A `disabledMcpjsonServers` entry in any settings file still rejects the server.

#### Server status detail

In `/mcp`, including a server's menu there, and in the [`/plugin`](/docs/en/plugins/install) manager, a remote HTTP or SSE server you've used before can show a `cached` status such as `cached 2h ago · connects on first use · 5 tools`. Claude Code loaded the server's tool list from its discovery cache, saved in a previous session. The tools are available from your first message.

> [!NOTE]
>
> The discovery cache and its `cached` status require Claude Code v2.1.221 or later.

The discovery cache is off by default unless a gradual rollout has enabled it for your account. Set [`MCP_DISCOVERY_CACHE=1`](/docs/en/env-vars) to turn it on, or `0` to opt out of the rollout. To keep one server out of the cache, set the `discoveryCache` field to `false` in that server's configuration. Before v2.1.238, the cache was on by default.

When you select **Disable** or **Clear authentication** from a server's menu in `/mcp`, Claude Code also discards that server's cache entry. **Reconnect** discards it too on a connected or failed server; on a `cached` server, **Reconnect** connects the server now and keeps the entry. The next time Claude Code connects to the server after discarding the entry, it fetches the tool list from the server instead of from the cache.

##### Connection failures and unconfigured servers

When a server's status is `✘ Failed to connect`, `claude mcp list` appends the failure detail to that status line, and `claude mcp get <name>` shows it on an `Issue:` line. The detail is the HTTP status or error code, plus any error text the server returned. The server's detail view in `/mcp` includes the same server-reported text in its `Issue:` row.

Claude Code redacts credential-like text from this detail and never includes the expanded server URL, which can carry secrets. Claude Code appends no detail to a `✘ Connection error` status, because the exception text it would print there can embed that URL.

When you complete authentication from `/mcp` and the connection still fails with an HTTP status or a transport error code, Claude Code adds that code and the origin of the server's URL to the message it prints after the attempt. The origin is the scheme and host, plus the port when the URL names one, such as `https://mcp.example.com`.

* The path and query never appear in that message.
* For a server in the local, project, or user [scope](#mcp-installation-scopes) or in managed MCP configuration, the origin shows the host as written in that configuration, so a `${VAR}` reference in the host isn't expanded in the message.
* For a failure with no status or error code, Claude Code shows the error text without the origin.

A remote server whose configuration has an empty `url` shows as `not configured` in `/mcp`, in `claude mcp list`, and in the [`/plugin`](/docs/en/plugins/install) manager, and Claude Code doesn't attempt to connect to it. A plugin can include a placeholder entry like this for a connector you configure later, so Claude Code doesn't report it as an error or a setup issue. The server's detail view in `/mcp` reads `No URL configured for this server`; set the entry's `url` to connect it.

#### Configuration warnings

Claude Code warns about the configuration problems below. Each entry says what Claude Code checks and how to clear the warning:

* **Hidden whitespace**: Claude Code warns when an MCP config value carries hidden leading or trailing whitespace, which often comes from pasting a token with a trailing newline. Claude Code checks `command`, `url`, each `args` entry, and the values and key names under `env` and `headers`. Claude Code shows the warning in `claude mcp list` output and in `/mcp`, naming the affected fields without echoing their values, for example `Leading or trailing whitespace in: headers.Authorization`. Claude Code doesn't trim the whitespace and uses the values exactly as written, so edit the configuration to remove it.
* **Same name in more than one scope**: if you define the same server name in more than one [scope](#mcp-installation-scopes) with different endpoints, Claude Code warns about the conflict in `claude mcp list` output and in `/mcp`. Claude Code stores OAuth sign-ins per endpoint, so when you authenticate the definition that loads in one project, you still need to sign in separately in a project where a different definition loads. Keep the endpoint you want and remove the others with `claude mcp remove <name> --scope <scope>`. In the warning, Claude Code quotes each scope's endpoint as written in your configuration, with [`${VAR}` references](#environment-variable-expansion-in-mcp-json) unexpanded, so it never shows a resolved value such as an API key.
* **Reserved names**: Claude Code reserves the names of its built-in servers, including `workspace`, `claude-in-chrome`, `computer-use`, `Claude Preview`, and `Claude Browser`. If your configuration defines a server with a reserved name, Claude Code skips it at load time and shows a warning asking you to rename it. `claude mcp add` rejects a reserved name with an error. `Claude Preview` and `Claude Browser` both name the built-in server that the [Claude Code desktop app's preview pane](/docs/en/desktop#preview-your-app) uses.
* **Missing environment variable**: if a [`${VAR}` reference](#environment-variable-expansion-in-mcp-json) in a server's configuration names a variable that isn't set and has no `:-default`, Claude Code warns in `claude mcp list` output and in `/mcp`, naming the variable, and still loads the server with the `${VAR}` text unexpanded. Set the variable or add a `${VAR:-default}` fallback. In a remote server's `url` and `headers`, some credential variables [read as empty](#credential-variables-that-read-as-empty) instead, with no warning.

#### Tool availability

The `/mcp` panel shows the tool count next to each connected server and flags servers that advertise the tools capability but expose no tools.

##### Tool counts in a cloud session

In a [cloud session](/docs/en/claude-code-on-the-web), a count such as `3 of 13 tools available` means Claude can't use the other 10. Check for these causes, among others:

* **A deny rule in your repository's `.claude/settings.json` names the tool or its whole server**: remove the [rule](/docs/en/permissions#mcp), if [your session reads that file](/docs/en/settings#settings-in-cloud-sessions)
* **The tool's full name is over 128 characters**: follow [the steps for an over-long name](/docs/en/errors#mcp-tool-name-over-128-characters)
* **The server lists the tool for its own interface and not for Claude**: if you maintain the server, add `model` to the tool's `_meta.ui.visibility` to give Claude the tool. Otherwise, there's nothing to fix.

##### Tools from a server that is still connecting

If your request needs tools from a server that is still connecting in the background, Claude waits for that server before continuing. How the wait happens depends on your configuration:

* **With [tool search](#scale-with-mcp-tool-search), the default**: the wait happens inside the `ToolSearch` call.
* **Without tool search**: Claude uses the `WaitForMcpServers` tool instead. Configurations without tool search include `ENABLE_TOOL_SEARCH=false` and a model earlier than Claude Opus 4.5, Claude Sonnet 4.5, and Claude Haiku 4.5 on Google Cloud's Agent Platform. For an `ANTHROPIC_BASE_URL` gateway, see [Tool search through an LLM gateway](#tool-search-through-a-gateway).
* **On a Microsoft Foundry [deployment hosted on Azure](https://platform.claude.com/docs/en/build-with-claude/claude-in-microsoft-foundry#hosting-options)**: Claude starts on the tool-search path rather than with `WaitForMcpServers`, since Claude Code discovers the deployment's server-side rejection only from the API. After Claude Code switches that deployment to [upfront loading](#scale-with-mcp-tool-search), tools from a server that finishes connecting become available on Claude's next request.

With tool search enabled, when a server finishes connecting while Claude is working, Claude Code lists the server's tool names to Claude on its next request in the same turn. Claude can then search for and call those tools without waiting for your next message.

After you resume a session, Claude can call a tool from the saved conversation while the tool's MCP server is still connecting. While the server is on its first connection attempt, Claude Code holds the call for up to 10 seconds and runs it once the tool is available. If the server doesn't connect in time, the call fails with the `No such tool available` [tool error](/docs/en/errors#no-such-tool-available).

### Disable a server without removing it

Toggle a server off in the `/mcp` panel to stop Claude Code from connecting to it without losing its configuration. Claude Code still lists the server in `/mcp`, marked as disabled.

When you toggle a server, Claude Code records your choice per project in `~/.claude.json`, in one of two lists that cover disjoint sets of servers:

* `disabledMcpServers`: an opt-out list for user-configured servers, plugin servers, servers your organization [provides through managed settings](/docs/en/managed-mcp#provide-servers-through-managed-settings), the claude.ai connectors Claude Code [fetches itself](#how-connectors-reach-claude-code), and built-in servers that default to on. Claude Code doesn't connect to a server you list here. When you disable a claude.ai connector with the per-project `/mcp` toggle described in [Disable claude.ai connectors](#disable-claude-ai-connectors), Claude Code writes it to this list under its display name, for example `claude.ai Slack`.
* `enabledMcpServers`: an opt-in list for built-in servers that default to off, such as `computer-use`. To turn on `computer-use`, see [Enable computer use](/docs/en/computer-use#enable-computer-use).

Claude Code consults exactly one of the two lists for each server, so neither list overrides the other. If you add a regular server to `enabledMcpServers`, or a default-off built-in server to `disabledMcpServers`, Claude Code ignores the entry.

`disabledMcpServers` and `enabledMcpServers` are unrelated to [`enabledMcpjsonServers`](/docs/en/settings-reference#enabledmcpjsonservers) and [`disabledMcpjsonServers`](/docs/en/settings-reference#disabledmcpjsonservers), which control approval of servers defined in a project's `.mcp.json` file.

### MCP client runtimes

On v2.1.323 or later, Claude Code connects to MCP servers only through the v2 client runtime. That runtime is built on [MCP TypeScript SDK 2.x](https://ts.sdk.modelcontextprotocol.io/v2/) and supports MCP protocol revision 2026-07-28.

On the v2 runtime, outside [compatibility mode](#compatibility-mode), Claude Code:

* Asks HTTP, stdio, and claude.ai connector servers whether they support revision 2026-07-28 and uses it with those that do. Other servers connect with the handshake from before that revision.
* Fails an [MCP OAuth sign-in](#authenticate-with-remote-mcp-servers) whose authorization response names an unexpected issuer.
* Sends [MCP OAuth](#authenticate-with-remote-mcp-servers) credentials only to a token endpoint served over HTTPS or at `localhost`, `*.localhost`, `127.0.0.1`, or `::1`. Sign-in fails for a server whose token endpoint uses `http://` anywhere else, such as a device on your local network. See [Refusing to send credentials to non-https token endpoint](/docs/en/errors#refusing-to-send-credentials-to-non-https-token-endpoint).

Anthropic can keep a specific server on the earlier handshake, or off its [notification stream](#notification-streams-on-the-v2-runtime), with a feature flag that Claude Code fetches.

To change whether Claude Code asks servers about revision 2026-07-28, set the [`MCP_PROTOCOL_NEGOTIATION`](/docs/en/env-vars) environment variable to one of these values:

* **`auto`**: use this value if an upgraded stdio server still connects on the earlier handshake. Don't set `auto` if your session uses [channels](#push-messages-with-channels), because that value can stop channel messages.
* **`legacy`**: use this value to stop Claude Code from asking servers about that revision.

With the variable unset, Claude Code can skip asking a stdio server about that revision for 7 days, for example after the server exits when asked.

#### Compatibility mode

If you start Claude Code v2.1.323 or later with [`MCP_SDK_GENERATION=v1`](/docs/en/env-vars), it runs the v2 runtime in compatibility mode. In that mode, Claude Code uses the earlier handshake and weaker sign-in checks:

* Every server connects with the handshake from before protocol revision 2026-07-28, whatever value you set for `MCP_PROTOCOL_NEGOTIATION`
* Tool calls don't become [MCP tasks](#mcp-tasks-that-run-on-the-server)
* An [MCP OAuth sign-in](#authenticate-with-remote-mcp-servers) continues when the authorization response names an unexpected issuer, or names none where the server's metadata promises one
* MCP OAuth token requests can go to an `http://` token endpoint that isn't at `localhost`, `*.localhost`, `127.0.0.1`, or `::1`

> [!WARNING]
>
> With `MCP_SDK_GENERATION=v1` set, a sign-in can complete during an authorization server mix-up attack, and your credentials can cross the network unencrypted. Remove the variable when your servers work without it.

To check whether a session with an MCP server runs in compatibility mode, start it with `claude --debug-file /tmp/claude-debug.log` and search that file for `mcp runtime arm`. In compatibility mode, that line ends with `(source: env_v1_compat)`.

### Dynamic tool updates

An MCP server can change the tools, prompts, or resources it offers while connected and send a `list_changed` notification. When one arrives:

* **In an interactive terminal session**, Claude Code fetches the updated list from that server, so you don't need to reconnect it.
* **In [non-interactive mode](/docs/en/headless) with the `-p` flag and in the [Agent SDK](/docs/en/agent-sdk/overview)**, Claude Code refreshes only the tool list on these notifications.

If a refresh request fails, Claude Code keeps the server's previously discovered tools, prompts, and resources until a later refresh succeeds.

#### Notification streams on the v2 runtime

Claude Code receives `list_changed` notifications from a server on [protocol revision 2026-07-28](#mcp-client-runtimes) over a stream it holds open. When the stream closes, Claude Code reopens it. If the stream keeps closing, Claude Code can wait about six hours before the next try, or stop trying for that connection.

Until the stream reopens, you keep the server's last fetched tools, prompts, and resources. To pick up its changes sooner, reconnect the server from `/mcp`.

### Automatic reconnection

Claude Code reconnects a remote server that drops mid-session and retries an HTTP or SSE server's first connection after a transient error. For a stdio server, see [Stdio servers that exit or fail to start](#stdio-servers-that-exit-or-fail-to-start).

#### Mid-session drops of a remote server

Claude Code first tries to reconnect a dropped remote server up to five times:

* **In an interactive session**: `/mcp` shows the server as pending while Claude Code reconnects. After five failed attempts, Claude Code marks the server as failed, or as needing authentication when the server needs authorizing again. Reconnect a failed server from `/mcp`.

  If `/mcp` shows the failed server as `retrying`, you can wait. Claude Code can keep retrying for up to about a day. To stop the retries, [disable the server for the project](#disable-a-server-without-removing-it) from `/mcp`.
* **In [`claude -p`](/docs/en/headless) runs and [Agent SDK](/docs/en/agent-sdk/overview) sessions**: if all five attempts fail, Claude continues without the server's tools until the server reconnects.

  If the last attempt fails with a transient error, such as a timeout, Claude Code can keep retrying an HTTP or SSE server for up to about a day.

  If the server [needs you to sign in again](#authenticate-with-remote-mcp-servers) and `claude mcp list` shows the server, run [`claude mcp login <name>`](#authenticate-from-the-command-line) in your shell before you retry the connection. To retry it yourself, start the `claude -p` run again, or [reconnect the server](/docs/en/agent-sdk/mcp#error-handling) from your Agent SDK code.

#### Failed first connections

When an HTTP or SSE server's first connection fails with a transient error, such as a 5xx response, a connection refused, or a timeout, Claude Code retries up to three times. If the connection still fails, Claude Code marks the server as failed.

Those retries don't apply in these cases:

* A stdio server's first connection. To try it again, see [Stdio servers that exit or fail to start](#stdio-servers-that-exit-or-fail-to-start)
* A WebSocket server's first connection. To try it again in an interactive terminal session, select **Reconnect** from the server's menu in `/mcp`
* An authentication or not-found error, because it requires a configuration change to resolve. When a [`headersHelper`](#use-dynamic-headers-for-custom-authentication) is the server's only source of the `Authorization` header, Claude Code retries an authentication error anyway, because it re-runs the helper on each attempt and can pick up a fresh credential

If a server times out while starting, raise [`MCP_TIMEOUT`](/docs/en/env-vars), in milliseconds, for example `MCP_TIMEOUT=120000 claude`.

#### Stdio servers that exit or fail to start

If a stdio server exits mid-session or fails its first connection, the way to start it again depends on how you run Claude Code:

* **In an interactive session**: Claude Code marks the server as failed. To start it again, select **Reconnect** from the server's menu in `/mcp`.
* **After an exit in a `claude -p` run or an Agent SDK session**: Claude Code starts the server again the next time Claude calls one of the server's tools.
* **After a failed first connection in a `claude -p` run**: Claude continues without the server's tools. To retry the connection, start the run again. When a plugin provides the server, new runs skip the connection for 15 minutes after a failure, so wait that long first or [retry sooner](/docs/en/errors#skipping-connection-recent-failure-cached).
* **After a failed first connection in an Agent SDK session**: Claude continues without the server's tools. To retry the connection, [reconnect the server](/docs/en/agent-sdk/mcp#error-handling) from your code.

#### Retry failed servers yourself

To retry every server that failed or needs authentication, run `/mcp reconnect all` at the Claude Code prompt in an interactive terminal session. This requires Claude Code v2.1.284 or later.

### Push messages with channels

An MCP server can also push messages directly into your session so Claude can react to external events like CI results, monitoring alerts, or chat messages. See [Channels](/docs/en/channels) to use an officially supported channel, or [Channels reference](/docs/en/channels-reference) to build your own.

On the [v2 runtime](#mcp-client-runtimes) outside [compatibility mode](#compatibility-mode), a channel server that negotiates MCP protocol revision 2026-07-28 can't deliver channel messages, so Claude Code doesn't register it as a channel. To keep a channel server on the earlier handshake, set [`MCP_PROTOCOL_NEGOTIATION`](/docs/en/env-vars) to `legacy`. Claude Code then stops asking your other servers about that revision too.

### Subscribe to events from an MCP server

If a connected server offers MCP events, such as a finished build, Claude can subscribe to one and start working when it arrives.

> [!WARNING]
>
> MCP events are in public beta and may change. If you run into problems, [open an issue](https://github.com/anthropics/claude-code/issues).
>
> Subscribe only to events from servers you trust. An event can contain text that other people wrote to steer Claude, known as [prompt injection](/docs/en/security#protect-against-prompt-injection), among other risks. Claude can act on an event with your current permissions while you're away.

MCP events require Claude Code v2.1.345 or later. To subscribe to events, use the following setup:

* **Account**: a claude.ai sign-in on a Pro, Max, or Ultra plan
* **Session**: a local, interactive terminal session with [Code Mode](/docs/en/code-mode) off
* **Connection**: no [LLM gateway](/docs/en/llm-gateway), and [feature-flag fetching](/docs/en/env-vars#features-that-need-feature-flag-fetching) on
* **Model**: one that [supports auto mode](/docs/en/permission-modes#eliminate-prompts-with-auto-mode)
* **Server**: an HTTP or stdio server on [protocol revision 2026-07-28](#mcp-client-runtimes) that you add to Claude Code, for example with `claude mcp add` or in `.mcp.json`. [claude.ai connectors](#use-mcp-servers-from-claude-ai) aren't supported yet

Claude can't subscribe in some permission modes, such as [`bypassPermissions`](/docs/en/permission-modes#skip-all-checks-with-bypasspermissions-mode) and [`dontAsk`](/docs/en/permission-modes#allow-only-pre-approved-tools-with-dontask-mode).

To turn events on, start Claude Code from your shell with this variable set:

> [tab] macOS, Linux, WSL
>
> ```bash theme={null}
> CLAUDE_CODE_EXPERIMENTAL_MCP_EVENTS=1 claude
> ```

> [tab] Windows PowerShell
>
> ```powershell theme={null}
> $env:CLAUDE_CODE_EXPERIMENTAL_MCP_EVENTS = "1"
> claude
> ```

Ask Claude which MCP events it can subscribe to. Then name one, such as `Subscribe to build.finished for the main branch`, and approve the permission prompt. If Claude has no tool for events, check the requirements at the start of this section. If you meet them, also set `CLAUDE_CODE_EXPERIMENTAL_CODE_MODE` to `0` to keep Code Mode off, and start a new session.

To stop a subscription, ask Claude to stop it, or run [`/tasks`](/docs/en/commands#all-commands), select the subscription, and press `x`. Exiting Claude Code or running `/clear` also ends it. Claude stops responding to events after 20 responses without a message from you. To resume, send a message.

### Time limits on MCP tool calls

To limit how long an MCP tool call can run, set a value in milliseconds:

* **Per server**: add a `timeout` of at least 1000 to that server's configuration entry. It caps the whole call, even while the server reports progress, and overrides `MCP_TOOL_TIMEOUT`
* **Across servers**: set [`MCP_TOOL_TIMEOUT`](/docs/en/env-vars). If the variable is unset, the limit is about 28 hours
* **Idle calls**: set [`CLAUDE_CODE_MCP_TOOL_IDLE_TIMEOUT`](/docs/en/env-vars), or use `0` for no idle limit. By default, a call with no response or progress fails after 30 minutes on stdio servers and five minutes on HTTP, SSE, WebSocket, and [claude.ai connector](#use-mcp-servers-from-claude-ai) servers. If you set a longer `timeout` on a server, its calls can stay idle that long. IDE and SDK in-process servers have no idle limit

To give an HTTP, SSE, or claude.ai connector server more than the default 60 seconds to start responding to each request, set [`MCP_TIMEOUT`](/docs/en/env-vars) or the server's `timeout` field above `60000`.

### Automatic backgrounding of long tool calls

An MCP tool call in the main conversation that runs past two minutes moves to a background task. Claude keeps working and gets the result when the call ends. In [Code Mode](/docs/en/code-mode), a call from code waits up to ten minutes before it becomes a background task, so that the code can get the result.

To follow or stop the task, run [`/tasks`](/docs/en/commands#all-commands). If you stop it, Claude doesn't get the result, and the server may still finish the work. The task ends when you exit the session. [MCP tasks](#mcp-tasks-that-run-on-the-server) on a remote server keep running.

You can change or turn off automatic backgrounding with these environment variables:

* **Change the threshold**: set [`CLAUDE_CODE_MCP_AUTO_BACKGROUND_MS`](/docs/en/env-vars) in milliseconds. If you lower it, calls from code in Code Mode still wait up to ten minutes
* **Turn it off**: set that variable to `0`
* **Turn it off along with [background commands](/docs/en/tools-reference#background-commands)**: set [`CLAUDE_CODE_DISABLE_BACKGROUND_TASKS`](/docs/en/env-vars) to `1`

These calls don't move to the background:

* Calls from [subagents](/docs/en/sub-agents), except an [MCP task in the cloud](#mcp-tasks-in-the-cloud)
* Calls to IDE servers
* Calls in [non-interactive mode](/docs/en/headless), unless `CLAUDE_AUTO_BACKGROUND_TASKS` is set to `1`
* Calls with an open [elicitation dialog](#respond-to-mcp-elicitation-requests), until you close it

### MCP tasks that run on the server

An MCP task is a long job, such as a report export or a build, that an MCP server runs itself using the [MCP tasks extension](https://modelcontextprotocol.io/extensions/tasks/overview). In the main conversation, Claude's tool call returns once the server accepts the job, so Claude keeps working unless you [make Claude wait](#make-claude-wait-for-the-result-of-an-mcp-task).

Meanwhile, the footer shows a count such as `1 MCP task`, and Claude Code follows the task by checking its status.

> [!NOTE]
>
> MCP tasks require Claude Code v2.1.304 or later. [What a call needs to become an MCP task](#requirements-for-mcp-tasks) lists the sessions and servers that get them.

#### Stop an MCP task or get its result

To stop a running task, select it in [`/tasks`](/docs/en/commands#all-commands) and press `x`, or ask Claude to. Claude Code permanently stops following the task and asks the server to cancel it, though the server may still finish it. Reconnect a disconnected server from `/mcp` first so the cancel request can go out.

When the task ends, a line such as this one appears in the transcript:

```text theme={null}
MCP task <server task id> (<server>/<tool>) completed.
```

Ask Claude for the result. When a [subagent's call](#requirements-for-mcp-tasks) becomes a task in a terminal session, the subagent waits for the result.

#### Answer a question from an MCP task

A running task can open an [elicitation dialog](#respond-to-mcp-elicitation-requests) to ask you for input. If `/tasks` is open, close it to see the dialog.

Unless you've set Claude to [wait for the result](#make-claude-wait-for-the-result-of-an-mcp-task), press `Esc` in the dialog to answer later. To reopen the question, run `/tasks`, open the task's details, and press `Enter`. Answering later requires Claude Code v2.1.324 or later.

Outside an interactive terminal session, check whether you can answer, because some sessions cancel the task:

* **[`claude -p`](/docs/en/headless) runs and Agent SDK sessions**: Claude Code asks the server to cancel the task, without running your [`Elicitation` hooks](/docs/en/hooks#elicitation) or calling the Agent SDK's `onElicitation` callback
* **VS Code and local desktop app sessions**: see [MCP tasks in VS Code and the desktop app](#mcp-tasks-in-vs-code-and-desktop)
* **Cloud sessions and claude.ai chats**: see [Answer an MCP task's question in the cloud](#mcp-task-questions-in-the-cloud)

#### Exit, clear, or resume while an MCP task runs

This table shows what happens to a running task when you leave, background, or return to a session:

| Situation | What happens to the task | What you can do |
| - | - | - |
| You run `/clear` or `/branch`, or `/resume` another session that isn't [running in the background](/docs/en/sessions#resume-a-running-background-session) | While Claude Code stays open, the result arrives in your current conversation | After an exit, `claude --resume` the session the task started in |
| You exit Claude Code without backgrounding the session | A remote server's task keeps running | Stop it in `/tasks` first, or resume the same session later |
| You [background the session](/docs/en/agent-view#send-the-session-to-the-background) and haven't [made Claude wait](#make-claude-wait-for-the-result-of-an-mcp-task) | A task started in the current main conversation moves to the background session if its server is remote, with no `headers` or [`headersHelper`](#use-dynamic-headers-for-custom-authentication) configured. Requires Claude Code v2.1.330 or later | If the task moved, [attach to the background session](/docs/en/agent-view#attach-to-a-session) and ask Claude for the result |
| You return interactively to the session that has the task and isn't running in the background: `claude --resume`, `claude --continue`, or `/resume` | Once the server connects, Claude Code follows the task again, and Claude gets the result if it finished meanwhile and the server still knows it | Keep the server's name and connection settings unchanged |
| You start a new session, use `--fork-session`, or resume in a one-shot `claude -p "<prompt>"` run | That session or run doesn't follow the task | Attach to the session that has the task, or resume that session interactively or with `--input-format stream-json` |

If an MCP task runs on a stdio server, let it finish or stop it in `/tasks` before you exit, unless the server's documentation says tasks continue after it stops. A stdio server's process stops when Claude Code exits.

#### What a call needs to become an MCP task

For the cloud, see [MCP tasks in cloud sessions and claude.ai chats](#mcp-tasks-in-the-cloud). Elsewhere, a tool call can become an MCP task only when it meets all of these conditions, and the server still decides on each call whether to start one:

* The server supports tasks and is an HTTP, stdio, or claude.ai connector server connected on [protocol revision 2026-07-28](#mcp-client-runtimes)
* Anthropic has turned MCP tasks on for your kind of session:
  * Terminal CLI sessions, [Agent SDK](/docs/en/agent-sdk/overview) sessions, and [GitHub Actions](/docs/en/github-actions) runs have them on v2.1.304 or later
  * For the VS Code extension and local sessions in the desktop app, see [MCP tasks in VS Code and the desktop app](#mcp-tasks-in-vs-code-and-desktop)
* If [feature-flag fetching is off](/docs/en/env-vars#features-that-need-feature-flag-fetching), for example on Amazon Bedrock or with telemetry turned off, you need an interactive terminal session on Claude Code v2.1.317 or later
* The call comes from one of these:
  * The main conversation
  * A non-[fork](/docs/en/sub-agents#fork-the-current-conversation) [subagent](/docs/en/sub-agents) that the main conversation started, in an interactive terminal session that [fetches feature flags](/docs/en/env-vars#features-that-need-feature-flag-fetching), on v2.1.331 or later. The server can't be one [defined in the subagent's own file](/docs/en/sub-agents#scope-mcp-servers-to-a-subagent)
* Either the session is interactive, or an [Agent SDK](/docs/en/agent-sdk/overview) session or a `claude -p` run reading `--input-format stream-json` has:
  * [`CLAUDE_AUTO_BACKGROUND_TASKS`](/docs/en/env-vars) at `1`
  * `CLAUDE_CODE_DISABLE_MCP_TASK_BACKGROUND` not `1`
  * `CLAUDE_CODE_MCP_AUTO_BACKGROUND_MS` not `0`

To get a task's result in an Agent SDK or stream-json session, keep the session's input open [until the task ends](/docs/en/headless#mcp-work-when-a-non-interactive-run-ends).

#### MCP tasks in VS Code and the desktop app

MCP tasks can work in the [VS Code extension](/docs/en/vs-code) and in local [desktop app](/docs/en/desktop) sessions. In both, you need Claude Code v2.1.331 or later and a session that [fetches feature flags](/docs/en/env-vars#features-that-need-feature-flag-fetching). For a [claude.ai connector](#use-mcp-servers-from-claude-ai) in the desktop app, you also need [Claude Desktop v18.57950.2 or later](/docs/en/desktop#check-your-version).

If a claude.ai connector's task asks a question in a local desktop app session, answer on the card that appears. If that session can't show the question at all, the app asks the connector's server to cancel the task.

Use a terminal session in these cases:

* **Server from `claude_desktop_config.json`**: it doesn't get tasks, so [add it to the CLI](#installing-mcp-servers) first
* **Task that asks questions, except a claude.ai connector's task in the desktop app**: unless you set an [`Elicitation` hook](/docs/en/hooks#elicitation) that accepts the request, Claude Code asks the server to cancel the task if you decline or if no form or prompt opens. You can answer without a terminal in these cases:
  * **VS Code**: a form can open on Claude Code v2.1.346 or later
  * **Desktop app**: a prompt can open if the task asks while Claude is still replying to your message

Once the server accepts the job, you can see or stop the task in VS Code's [`/tasks`](/docs/en/vs-code-guide#monitor-background-processes) or the desktop app's [**Background tasks** pane](/docs/en/desktop#watch-background-tasks). If no row appears while Claude waits on the call, or the tool fails, check these causes:

* **`CLAUDE_CODE_MCP_AUTO_BACKGROUND_MS` at `0` or `CLAUDE_CODE_DISABLE_MCP_TASK_BACKGROUND` at `1`**: remove it, for example from `env` in [`settings.json`](/docs/en/settings), and start a new session
* **Claude Code earlier than v2.1.331**: check the version in [VS Code](/docs/en/vs-code-troubleshooting#a-button-or-command-is-missing) or the [desktop app](/docs/en/desktop#claude-code-version-in-the-code-tab), then update the extension or app and start a new session. If the latest update still carries an earlier version, use a terminal session until an update brings v2.1.331 or later.
* **First session after an update**: MCP tasks [can be missing in that session](/docs/en/env-vars#first-session-after-an-install-or-upgrade), so start another one

If the call still doesn't become a task after these checks, use a terminal session. If it doesn't become one there either, see [What a call needs to become an MCP task](#requirements-for-mcp-tasks).

#### MCP tasks in cloud sessions and claude.ai chats

MCP tasks work in the cloud with [claude.ai connectors](#use-mcp-servers-from-claude-ai) that support them on [protocol revision 2026-07-28](#mcp-client-runtimes). Tool calls can become tasks in these places:

* [Cloud sessions](/docs/en/claude-code-on-the-web) you start yourself in Anthropic-hosted environments
* Claude Code's [cloud scheduled tasks](/docs/en/routines) that you create yourself and run in Anthropic-hosted environments
* New sessions that you start with the **Cowork** option in the message box and that [run in the cloud](https://support.claude.com/en/articles/15811196-what-to-expect-with-claude-cowork-in-the-cloud)
* New chats in the [unified Claude experience](https://support.claude.com/en/articles/16761823-claude-cowork-and-chat-are-one-claude) on Pro, Max, Ultra, Team, and Enterprise plans

Not every existing chat has tasks. If a tool that works only as a task fails in a chat or Cowork session, try a new one. If it also fails in the new chat or session, run the tool from a terminal session.

Only some accounts get MCP tasks in these other places:

* New chats in the unified Claude experience on the Free plan
* [Recurring work that you schedule](https://support.claude.com/en/articles/13854387-schedule-recurring-tasks-in-cowork) from a chat or from Cowork

You can't turn MCP tasks on for your account in a setting. If a tool that works only as a task fails in one of those places, run it from a terminal session on a paid plan.

In cloud sessions, servers from `.mcp.json` or a plugin get no tasks, so a tool that works only as a task returns the server's error. Add a remote server as a connector instead.

Expect calls without tasks in cases such as these, and run a tool that needs tasks from a terminal session:

* Claude Code's cloud scheduled tasks in [self-hosted environments](/docs/en/self-hosted-environments)
* Chats and Cowork sessions in organizations with [HIPAA](/docs/en/hipaa-setup) or [zero data retention](/docs/en/zero-data-retention) enabled

In cloud sessions and chats that have tasks, a [subagent](/docs/en/sub-agents)'s call can become a task too. This needs a subagent that the main conversation started and that isn't a [fork](/docs/en/sub-agents#fork-the-current-conversation). The subagent gets the result if the task ends within two minutes. For a longer task, [the result](#mcp-task-results-in-the-cloud) goes to the main conversation.

#### Answer an MCP task's question in the cloud

When a task asks you a question in a cloud session or claude.ai chat, select **Allow** if a permission prompt appears, then answer in the form that opens. If the prompt is denied or the form closes before you answer, the task keeps waiting, so ask Claude to show the question again.

You can't answer in the **Cowork** option, in Claude Code's [cloud scheduled tasks](/docs/en/routines), or in recurring work that you schedule from a chat or from Cowork. If Claude reports there, or in any other session or chat, that the question cancelled the MCP task, start the MCP task again from an interactive terminal session.

#### Check or stop an MCP task in the cloud

To check on or stop a running MCP task, ask Claude in the cloud session or claude.ai chat that started it, for example `stop the export task`. In a claude.ai chat on a computer, you can also hover over the tool call that started the task and select **Stop** if it appears.

The server may still finish the job after either kind of stop, so ask Claude to check the task afterward. If the job still runs, look for a way to cancel it in the server's other tools or in the service that runs it.

#### Get an MCP task's result in the cloud

If a task's result hasn't arrived in a cloud session or chat, send a message so Claude Code checks the task again. You can leave while a task runs. When it completes or fails, Claude usually picks up the result unprompted, even in a session that stopped for inactivity.

These are the next steps when Claude reports a problem with the task:

* **The task was cancelled because it asked you a question**: you [can't answer](#mcp-task-questions-in-the-cloud) in that session or chat, so start the task again from an interactive terminal session
* **Tracking stopped after failed status checks**: the job can still be running, so ask Claude to check it again. If no result follows, ask Claude to find the outcome with the server's other tools
* **The server no longer knows the task**: the result may be lost, so ask Claude to find the outcome with the server's other tools before you run the job again
* **The task reached the seven-day tracking limit**: the job can still be running. In a cloud session, ask Claude to check it again. In a chat, ask Claude to find the outcome with the server's other tools

#### Status messages on an MCP task

These messages, in a task's `/tasks` entry or its closing transcript line, mean Claude Code can't reach the server or the task. While one shows in `/tasks`, the job may still be running, and Claude Code keeps checking. The `300s` and configuration messages stay on the entry even after contact returns.

| Message | What you can do |
| - | - |
| `reconnecting…` | If it remains, reconnect from `/mcp` |
| `server '<name>' did not reconnect within 300s` | Reconnect from `/mcp` |
| `needs a sign-in to <server>` or `server '<name>' asked for a sign-in, and none was accepted within 300s` | Sign in from `/mcp` |
| `status requests come back with errors; retrying…` or `the server rejected this task's id; asking again…` | Wait while Claude Code retries |
| `status requests to server '<name>' came back with errors, and none succeeded in 300s` | Check the server's health or logs |
| `server '<name>' is not configured in this session; the task may still be running on it` | If a claude.ai connector is still loading, wait for it. Otherwise, restore the server under the same name, then resume the session again |
| A message beginning `server '<name>' was reconfigured to a different transport since this task was created` | Restore the earlier connection settings, such as the URL, command, args, env, headers, or timeout, then resume the session again |
| A transcript line ending `outcome unknown.` | Claude Code stopped following the task, and a second call may repeat the work. Before calling the tool again, find out from the server what was done, for example by asking Claude to use the server's other tools |

#### Time limits on MCP tasks

Outside [cloud sessions and claude.ai chats](#mcp-task-results-in-the-cloud), a task in the background has no Claude Code time limit by default. The [tool call time limits](#time-limits-on-mcp-tool-calls), including the wall-clock limit and the idle timeout, apply until the server answers the call with the task. If you [make Claude wait](#make-claude-wait-for-the-result-of-an-mcp-task), they apply for the whole task. Answered status checks count as activity for the idle timeout.

#### Make Claude wait for the result of an MCP task

To make Claude wait for a task's result in an interactive terminal session, set one of two environment variables, for example in the `env` block of [`settings.json`](/docs/en/settings):

* **[`CLAUDE_CODE_MCP_AUTO_BACKGROUND_MS`](/docs/en/env-vars) set to `0`**: Claude waits for every MCP tool call until the call ends
* **[`CLAUDE_CODE_DISABLE_MCP_TASK_BACKGROUND`](/docs/en/env-vars) set to `1`**: Claude waits for a task's result. While [automatic backgrounding](#automatic-backgrounding-of-long-tool-calls) is on, the call moves to a background task after two minutes by default. Stay in the session until the call ends, because you lose its result when you exit or background the session

While Claude waits, pressing `Esc` or reaching the [wall-clock limit or idle timeout](#time-limits-on-mcp-tasks) ends the call, and Claude Code asks the server to cancel the task.

This example makes Claude wait for every MCP tool call:

```json settings.json theme={null}
{
  "env": {
    "CLAUDE_CODE_MCP_AUTO_BACKGROUND_MS": "0"
  }
}
```

### MCP tasks for server authors

If you build an MCP server, you can answer a long-running `tools/call` with a task. The [MCP tasks extension](https://modelcontextprotocol.io/extensions/tasks/overview) defines the messages you send. On a [protocol revision 2026-07-28](#mcp-client-runtimes) connection, each request carries Claude Code's client capabilities at `params._meta["io.modelcontextprotocol/clientCapabilities"]`, with `"io.modelcontextprotocol/tasks": {}` under `extensions`. A `tools/call` request that [can't become a task](#requirements-for-mcp-tasks) omits that extension.

For a tool whose `tools/list` entry names an [MCP App](https://claude.com/docs/connectors/building/mcp-apps/getting-started) view to all clients, calls from a claude.ai chat's main conversation omit the extension too. To answer those calls, finish the work and return the tool's output in the `tools/call` response.

#### Answer the call with a task

Answer with a task only when the request carries the extension, or the call fails with the tool error `Unsupported result type 'task' for tools/call`. The call fails the same way if your answer has no `taskId` or no valid `status`. The task object is the JSON-RPC `result` of your `tools/call` response, needs no `content` array, and here includes the optional `statusMessage` and `pollIntervalMs`:

```json theme={null}
{
  "resultType": "task",
  "taskId": "build-7f3a9c2e",
  "status": "working",
  "statusMessage": "Compiling, 40 of 212 files done",
  "createdAt": "2026-10-22T14:03:07Z",
  "lastUpdatedAt": "2026-10-22T14:03:07Z",
  "ttlMs": null,
  "pollIntervalMs": 10000
}
```

| Field | How Claude Code handles it |
| - | - |
| `resultType` | Set it to `"task"` to mark the reply as a task. Without it, Claude Code reads the reply as a plain result |
| `taskId` | Required. At most 1,024 printable ASCII characters with no spaces, or the call fails with a tool error beginning `MCP server "<name>" returned a malformed task handle for tool "<tool>"`. Keep the ID answerable across connections, because after a resume Claude Code asks about it on a new connection |
| `status` | Required. One of `working`, `input_required`, `completed`, `failed`, or `cancelled`. Another value gives the `Unsupported result type` error |
| `createdAt`, `lastUpdatedAt`, `ttlMs` | Required by the tasks extension, and `ttlMs` may be `null`. Claude Code doesn't drop a task because its `ttlMs` has passed |
| `pollIntervalMs` | Optional. Milliseconds between `tasks/get` requests, read again from each `tasks/get` response. Outside the cloud, Claude Code clamps the value to between 250 and 30000, and uses 2000 when the field is absent or `null`. For the cloud, see [Choose a time to live and a poll interval](#choose-a-time-to-live-and-a-poll-interval) |
| `statusMessage` | Optional. `/tasks` shows the value from your latest `tasks/get` response, not this first one, and a response that omits the field clears it. A [status message from Claude Code](#status-messages-on-an-mcp-task) can take its place |

Claude Code accepts a task answer that omits `createdAt`, `lastUpdatedAt`, or `ttlMs`, or that sets `pollIntervalMs` to `null`. Before v2.1.317, the call failed with the `Unsupported result type` error instead. To work with those versions too, send the three fields that the tasks extension requires, and send `pollIntervalMs` as a number or not at all.

Before v2.1.332, the `taskId` limit was 128 characters. To work with those versions too, keep your IDs within 128.

On an HTTP or claude.ai connector server, the task answer has to start within the [per-request timer](#time-limits-on-mcp-tool-calls), so accept the job and answer first, then do the work.

#### Report status, results, and questions

Right after the task answer, Claude Code sends `tasks/get` with `{ "taskId": ... }`, then repeats it once per [poll interval](#choose-a-time-to-live-and-a-poll-interval). The tasks extension requires your response to carry `"resultType": "complete"` along with `taskId`, `status`, `createdAt`, `lastUpdatedAt`, and `ttlMs`. `ttlMs` may be `null`, and `statusMessage` and `pollIntervalMs` are optional.

This example reports the build as done:

```json theme={null}
{
  "resultType": "complete",
  "taskId": "build-7f3a9c2e",
  "status": "completed",
  "createdAt": "2026-10-22T14:03:07Z",
  "lastUpdatedAt": "2026-10-22T14:09:41Z",
  "ttlMs": null,
  "result": {
    "content": [{ "type": "text", "text": "Build succeeded: 212 files, 0 warnings" }]
  }
}
```

| Status, method, or response | How Claude Code handles it |
| - | - |
| `working` | Keeps polling |
| `completed` | Gives Claude the normal `tools/call` result in the top-level `result` object. `isError: true` in it is reported as a failure |
| `failed` | Tells Claude the `message` of the top-level `error` object `{ code, message, data }`, which the tasks extension requires on a failed task. Without that `message`, Claude gets `statusMessage` instead, or else `Task failed` |
| `cancelled` | Tells Claude `statusMessage`, or else `Task was cancelled by the server` |
| `input_required` | Reads `inputRequests`, an object that maps a key you choose to `{ method, params }`. Claude Code answers each key once through `tasks/update` with `{ taskId, inputResponses }`, where `inputResponses` maps the same key to that request's result. Keys beyond 16 per task are ignored |
| Methods in `inputRequests` | `elicitation/create` reaches a person in interactive terminal sessions. For the cloud, see [where a person can answer](#mcp-task-questions-in-the-cloud). `roots/list` is served outside the cloud. Don't depend on it in [cloud sessions and claude.ai chats](#mcp-tasks-in-the-cloud). When Claude Code can't serve a request, it asks the server to cancel the task |
| Another `status` value | Claude Code asks the server to cancel the task and reports it to Claude as failed |
| JSON-RPC error `-32602` | Read as an unknown task ID. For a task in the background outside the cloud, Claude Code keeps asking for up to five minutes, then reports the outcome to Claude as unknown. In cloud sessions and claude.ai chats, expect about five minutes of retries too, then a report that [the server no longer knows the task](#mcp-task-results-in-the-cloud) |
| `tasks/cancel` | Sent, for example, when Claude or the person stops the task while the server is connected. Not sent on exit |
| `tasks/result`, `tasks/list`, `notifications/tasks` | Not used, so put the outcome in your `tasks/get` responses |

#### Choose a time to live and a poll interval

Keep a finished task's result for at least an hour, and longer if you can. A person can exit while a remote server's task runs and [resume the session](#exit-clear-or-resume-while-an-mcp-task-runs) later. Claude then gets the result only if your server still knows the task.

Set `ttlMs` and `pollIntervalMs`, both in milliseconds, in your `tools/call` answer and your `tasks/get` responses:

* **`ttlMs`**: report how long your server keeps the task, counted from the task's creation. Send your longest run time plus the time you keep the result, such as `5400000` for a 30-minute job and one hour. Send `null` if your server keeps tasks with no time limit
* **`pollIntervalMs`**: send 10000 to 30000 for a job that runs longer than a minute, so your server answers fewer status checks. For a shorter job, send 2000 so Claude gets the result sooner

In [cloud sessions and claude.ai chats](#mcp-tasks-in-the-cloud), status checks can come less often than your `pollIntervalMs` asks, so plan for these intervals:

* **A new task**: expect checks to follow a `pollIntervalMs` from 1000 to 30000. A lower value can be raised to 1000. If you omit the field, expect at most 10 seconds between checks
* **An older task**: allow for checks that slow to every 10 seconds once the task is a minute old, and to every 30 seconds after 10 minutes
* **A value above 30000**: checks can follow it as sent and delay the result, so stay at 30000 or below

### Plugin-provided MCP servers

[Plugins](/docs/en/plugins/overview) can bundle MCP servers that provide tools and integrations when you enable the plugin.

**How plugin MCP servers work**:

* Plugins define MCP servers in `.mcp.json` at the plugin root or inline in `plugin.json`
* When you enable a plugin, Claude Code starts its MCP servers automatically
* Claude Code offers plugin MCP tools alongside manually configured MCP tools
* You add and remove plugin servers by installing or uninstalling the plugin, not with `/mcp` commands. You can still [toggle an installed plugin server off](#disable-a-server-without-removing-it) in `/mcp`, which stops Claude Code from connecting to it without removing the plugin

**Example plugin MCP configuration**:

In `.mcp.json` at plugin root:

```json theme={null}
{
  "mcpServers": {
    "database-tools": {
      "command": "${CLAUDE_PLUGIN_ROOT}/servers/db-server",
      "args": ["--config", "${CLAUDE_PLUGIN_ROOT}/config.json"],
      "env": {
        "DB_URL": "${DB_URL}"
      }
    }
  }
}
```

Or inline in `plugin.json`:

```json theme={null}
{
  "name": "my-plugin",
  "mcpServers": {
    "plugin-api": {
      "command": "${CLAUDE_PLUGIN_ROOT}/servers/api-server",
      "args": ["--port", "8080"]
    }
  }
}
```

**Plugin MCP features**:

* **Automatic lifecycle**: servers connect and disconnect at these points:
  * At session startup, Claude Code connects the servers for enabled plugins automatically. In `/mcp`, a remote (HTTP or SSE) plugin server you've used before can show the [`cached` status](#server-status-detail) instead. When a stdio plugin server's connection failed less than 15 minutes earlier, Claude Code [skips the connection](/docs/en/errors#skipping-connection-recent-failure-cached)
  * If you enable or disable a plugin during a session, Claude Code connects or disconnects its MCP servers when the change applies. [Apply plugin changes without restarting](/docs/en/plugins/cli-reference#reload-plugins) describes when that is. In a session without an interactive terminal, `/reload-plugins` doesn't connect or disconnect plugin MCP servers; those changes take effect in your next session
  * When you reload, Claude Code keeps the live connections of plugin servers whose configuration is unchanged, and does the same when you [replace the session's MCP server list](/docs/en/agent-sdk/typescript#mcpsetserversresult) from the Agent SDK without naming them
  * When you [move the session with `/cd`](/docs/en/permissions#move-the-session-to-another-directory) on v2.1.246 or later, Claude Code connects the servers of plugins the new directory's settings enable. It skips [plugins that need an install](/docs/en/plugins/loading#enabled-in-project-settings-but-not-installed) and disconnects the servers of plugins that are no longer enabled.
  * In [cloud sessions](/docs/en/claude-code-on-the-web), an MCP call to a plugin server that isn't connected yet, such as right after an idle session wakes, starts the server on demand and waits for it to connect
* **Path placeholders**: `${CLAUDE_PLUGIN_ROOT}` resolves to the plugin's installation directory, `${CLAUDE_PLUGIN_DATA}` to its [persistent state](/docs/en/plugins/components#path-variables-and-persistent-data) directory, and `${CLAUDE_PROJECT_DIR}` to the stable project root. Substitution applies to:
  * `stdio` servers: `command`, `args`, `env`
  * `http`, `sse`, and `ws` servers: `url`, `headers`, and `headersHelper`
* **User environment access**: access to the same environment variables as manually configured servers
* **Multiple transport types**: support for stdio, SSE, HTTP, and WebSocket transports, though transport support may vary by server

Plugin servers appear in `/mcp` with indicators showing they come from plugins.

`claude mcp get` hides the values configured for a plugin's stdio or WebSocket server, because they can carry credentials:

* **stdio server**: it prints `Command: stdio` and each environment variable as `NAME=[REDACTED]`
* **WebSocket server**: it prints `URL: ws` and each header as `<name>: [REDACTED]`, and `claude mcp list` shows `ws` in place of the URL

To see what the plugin configured, [find the plugin on disk](/docs/en/plugins/loading#find-plugins-on-disk) and read its `.mcp.json` or `plugin.json`.

**Plugin MCP tool names**:

Tools from a plugin-bundled MCP server include both the plugin name and the server key in their callable name. The full form is `mcp__plugin_<plugin-name>_<server-name>__<tool-name>`, where any character outside `A-Z`, `a-z`, `0-9`, `_`, and `-` is replaced with `_`. For the `database-tools` server bundled in a plugin named `my-plugin`, a `query` tool is callable as:

```
mcp__plugin_my-plugin_database-tools__query
```

Use this full name when referencing the tool in [permission rules](/docs/en/permissions), a skill's `allowed-tools` list, a [subagent's `tools` field](/docs/en/sub-agents#available-tools), or a [hook matcher](/docs/en/hooks#match-mcp-tools). A hook matcher written against the bare server key, such as `mcp__database-tools__.*`, never fires for a plugin-bundled server.

The server itself registers under the scoped name `plugin:<plugin-name>:<server-name>`, such as `plugin:my-plugin:database-tools`. Use that name where a configured server name is expected, such as an [`mcp_tool` hook's `server` field](/docs/en/hooks#mcp-tool-hook-fields).

See the [plugin components reference](/docs/en/plugins/components#mcp-servers) for details on bundling MCP servers with plugins.

## MCP installation scopes

MCP servers can be configured at three scopes. The scope you choose controls which projects the server loads in and whether the configuration is shared with your team. Administrators can also deploy or provide servers for every user via [managed configuration](#managed-mcp-configuration).

| Scope | Loads in | Shared with team | Stored in |
| - | - | - | - |
| [Local](#local-scope) | Current project only | No | `~/.claude.json` |
| [Project](#project-scope) | Current project only | Yes, via version control | `.mcp.json` in project root |
| [User](#user-scope) | All your projects | No | `~/.claude.json` |

### Local scope

Local scope is the default. A local-scoped server loads only in the project where you added it and stays private to you. Claude Code stores it in `~/.claude.json` under that project's path. Use local scope for personal development servers, experimental configurations, or servers with credentials you don't want in version control.

> [!NOTE]
>
> The term "local scope" for MCP servers differs from general local settings. MCP local-scoped servers are stored in `~/.claude.json` (your home directory), while general local settings use `.claude/settings.local.json` (in the project directory). See [Settings](/docs/en/settings#where-settings-live) for details on settings file locations.

```bash theme={null}
# Add a local-scoped server (default)
claude mcp add --transport http stripe https://mcp.stripe.com

# Explicitly specify local scope
claude mcp add --transport http stripe --scope local https://mcp.stripe.com
```

The command writes the server into the entry for your current project inside `~/.claude.json`. The example below shows the result when you run it from `/path/to/your/project`:

```json theme={null}
{
  "projects": {
    "/path/to/your/project": {
      "mcpServers": {
        "stripe": {
          "type": "http",
          "url": "https://mcp.stripe.com"
        }
      }
    }
  }
}
```

### Project scope

Project-scoped servers enable team collaboration by storing configurations in a `.mcp.json` file at your project's root directory. When you add a project-scoped server, Claude Code automatically creates or updates this file with the appropriate configuration structure. Check `.mcp.json` into version control so everyone on your team gets the same MCP tools and services.

```bash theme={null}
# Add a project-scoped server
claude mcp add --transport http shared-server --scope project https://example.com/mcp
```

The resulting `.mcp.json` file follows a standardized format:

```json theme={null}
{
  "mcpServers": {
    "shared-server": {
      "type": "http",
      "url": "https://example.com/mcp"
    }
  }
}
```

For security reasons, Claude Code prompts for approval in interactive sessions before using project-scoped servers from `.mcp.json` files. To reset those approval choices, run `claude mcp reset-project-choices`.

In `claude -p` runs, [Agent SDK](/docs/en/headless) sessions, and [cloud sessions](/docs/en/claude-code-on-the-web) outside a [project](/docs/en/claude-projects#what-threads-pick-up-from-your-repositories)'s threads, Claude Code can't show that prompt: it loads project-scoped servers without asking. Claude Code also skips the prompt in a session you start in `bypassPermissions` mode with [`skipDangerousModePermissionPrompt`](/docs/en/settings-reference#skipdangerousmodepermissionprompt) set in your user settings or in managed settings. To keep a server out anyway:

* Add it to [`disabledMcpjsonServers`](/docs/en/settings-reference#disabledmcpjsonservers), which blocks it in every permission mode.
* Exclude project settings entirely with [`--setting-sources`](/docs/en/cli-reference#cli-flags) or the SDK's `settingSources` option.
* Start the session with [`--strict-mcp-config`](/docs/en/cli-reference#cli-flags). Claude Code then loads the servers you pass with `--mcp-config` and skips the ones configured in places such as `.mcp.json`. Skipping the approval prompt for the project-scoped servers Claude Code isn't loading requires Claude Code v2.1.246 or later. See [Exclusive control with managed-mcp.json](/docs/en/managed-mcp#exclusive-control-with-managed-mcp-json) for what the flag does under a managed MCP file.

[Project server approvals and workspace trust](#project-server-approvals-and-workspace-trust) covers how approvals committed to the repository interact with workspace trust.

### User scope

To use a server across the projects on your machine, add it at user scope. Claude Code stores it in `~/.claude.json`, private to your user account.

```bash theme={null}
# Add a user server
claude mcp add --transport http hubspot --scope user https://mcp.hubspot.com/anthropic
```

### Scope hierarchy and precedence

When the same server is defined in more than one place, Claude Code connects to it once, using the definition from the highest-precedence source. The entire server entry from that source is used; fields are not merged across scopes.

1. Local scope
2. Project scope
3. User scope
4. [Plugin-provided servers](/docs/en/plugins/components#mcp-servers)
5. [claude.ai connectors](#use-mcp-servers-from-claude-ai). In `claude -p`, Agent SDK, and VS Code sessions, connectors rank above plugin-provided servers.

Claude Code matches duplicates across the three scopes by name. It matches plugins and connectors by endpoint, so one that points at the same URL or command as an enabled server above counts as a duplicate.

Two URL spellings count as the same endpoint when they differ only in the letter case of the scheme or host, the scheme's default port, such as `:443` on `https`, or a trailing slash. A different path, query string, userinfo, or non-default port makes two servers.

A server your organization provides through the [`managedMcpServers`](/docs/en/managed-mcp#provide-servers-through-managed-settings) managed setting ranks above all of these, so when one of them duplicates it, Claude Code connects the organization's definition. Requires Claude Code v2.1.259 or later.

### Environment variable expansion in `.mcp.json`

Claude Code supports environment variable expansion in `.mcp.json` files, allowing teams to share configurations while maintaining flexibility for machine-specific paths and sensitive values like API keys.

You can reference an environment variable in a server's `command`, `args`, `env`, `url`, or `headers` value, in either of two forms:

* `${VAR}`: expands to the value of environment variable `VAR`
* `${VAR:-default}`: expands to the value of `VAR` if `VAR` is set, or to `default` if it is unset

#### Example with variable expansion

In this server entry, the URL is the value of `API_BASE_URL` followed by `/mcp`, with `https://api.example.com` as the default, and the API key comes from `API_KEY`:

```json theme={null}
{
  "mcpServers": {
    "api-server": {
      "type": "http",
      "url": "${API_BASE_URL:-https://api.example.com}/mcp",
      "headers": {
        "Authorization": "Bearer ${API_KEY}"
      }
    }
  }
}
```

#### Unset variables without a default

If a referenced environment variable isn't set and has no default value, Claude Code reports a missing-variable warning for that server in `claude mcp list` output. Set the variable or add a `:-default` fallback so the server starts with the value you intend. In a remote server's `url` and `headers`, some credential variables [read as empty](#credential-variables-that-read-as-empty), with no warning.

#### Variables set to an empty string

If you set a variable to an empty string, it counts as set, so a `${VAR:-default}` reference expands to the empty string rather than to `default`. With the [example server](#example-with-variable-expansion), if you set `API_BASE_URL` to an empty string, its `url` becomes `/mcp` and `claude mcp list` reports `'url' is not a valid URL`. To use the default, unset the variable rather than setting it to an empty string.

#### Credential variables that read as empty

In a remote server's `url` and `headers`, Claude Code reads credential variables from your environment as empty rather than expanding them. This keeps a project's `.mcp.json` or a plugin from sending your Claude Code or cloud provider credentials to a server it names. If you write `Bearer ${ANTHROPIC_AUTH_TOKEN}`, the server receives `Bearer ` with no credential and rejects the request, usually with a `401`. Claude Code reports that as a failed connection.

The covered names are:

* Claude Code's own credentials, such as `ANTHROPIC_API_KEY` and `ANTHROPIC_AUTH_TOKEN`
* Your cloud provider's credentials, such as `AWS_BEARER_TOKEN_BEDROCK`
* Other credentials your environment carries, such as `HTTPS_PROXY` and `NPM_TOKEN`

A covered name reads as empty whether or not you have set the variable, and a `:-default` fallback on it is ignored. A provider base URL such as `ANTHROPIC_BASE_URL` still expands, so `"url": "${ANTHROPIC_BASE_URL}/mcp"` works, unless the URL's value itself embeds a credential such as a username and password.

A name outside this set, such as `API_KEY`, expands as written. To give the server one of the covered credentials, copy it into a variable with a name of your own and reference that name instead.

When a remote server's `url` or `headers` references a covered variable you have set, Claude Code names it in a debug-log line. To read the line, run `claude --debug-file /tmp/claude-debug.log` and search that file for `never expanded toward a remote server`.

#### How references appear in `/mcp` and CLI output

For a server in the local, project, or user [scope](#mcp-installation-scopes), the following surfaces show a `${VAR}` reference by name rather than as its resolved value:

* The URL or command line in a server's `/mcp` detail view
* `claude mcp list` and `claude mcp get` output

For a server your organization provides through the `managedMcpServers` setting, these surfaces show [the URL's host only](/docs/en/managed-mcp#what-users-can-see-and-change).

To check what `claude mcp list`, `claude mcp get`, and `/mcp` show when a connection fails, see [Server status detail](#server-status-detail).

## Practical examples

### Example: Connect to GitHub for code reviews

GitHub's remote MCP server authenticates with a GitHub personal access token passed as a header. To get one, open your [GitHub token settings](https://github.com/settings/personal-access-tokens), generate a new fine-grained token with access to the repositories you want Claude to work with, then add the server:

```bash theme={null}
claude mcp add --transport http github https://api.githubcopilot.com/mcp/ \
  --header "Authorization: Bearer YOUR_GITHUB_PAT"
```

Replace `YOUR_GITHUB_PAT` with your personal access token. The `claude mcp add` command saves the configuration without validating credentials, so a placeholder value is accepted here but the server fails to connect later. To verify the connection, run `/mcp` and check that the server's row shows a checkmark. A server with bad credentials shows an ✘ instead, and its [failure detail](#server-status-detail) includes the HTTP status the server returned, such as a 401.

Then work with GitHub:

```text wrap theme={null}
Review PR #456 and suggest improvements
```

```text wrap theme={null}
Create a new issue for the bug we just found
```

```text wrap theme={null}
Show me all open PRs assigned to me
```

### Example: Query your PostgreSQL database

[DBHub](https://github.com/bytebase/dbhub), the `@bytebase/dbhub` package, is an MCP server that connects Claude to a relational database through the connection string you pass in `--dsn`. Use a read-only database user in the connection string so the queries Claude runs can't modify data:

```bash theme={null}
claude mcp add --transport stdio db -- npx -y @bytebase/dbhub \
  --dsn "postgresql://readonly:pass@prod.db.com:5432/analytics"
```

To confirm the server starts, run `/mcp` and check that the `db` row shows a checkmark.

Then query your database naturally:

```text wrap theme={null}
What's our total revenue this month?
```

```text wrap theme={null}
Show me the schema for the orders table
```

```text wrap theme={null}
Find customers who haven't made a purchase in 90 days
```

## Authenticate with remote MCP servers

To sign in to an HTTP or SSE server that uses OAuth 2.0, run `/mcp` [in an interactive session](#sign-in-to-an-mcp-server-from-a-session) or `claude mcp login <name>` [in your shell](#authenticate-from-the-command-line). For a `claude -p` or Agent SDK run, sign in on the same machine before you start the run. Some servers need [pre-configured credentials](#use-pre-configured-oauth-credentials) first, and you connect [some Anthropic-hosted connectors](#use-mcp-servers-from-claude-ai) on claude.ai instead.

Claude Code marks a remote server as needing authentication when the server responds with `401 Unauthorized` or `403 Forbidden`. What Claude Code shows depends on the server:

* For a server you haven't signed in to, either status code flags it in `/mcp` so you can complete the OAuth flow.
* For a [claude.ai connector](#use-mcp-servers-from-claude-ai), a `401` caused by claude.ai rejecting your session token doesn't flag the connector, because re-authorizing the connector can't fix your login. Claude Code shows the [session-token-rejected state](/docs/en/errors#claude-ai-rejected-the-session-token) instead.
* For a server that rejects your configured `Authorization` header while connecting, you see a failed connection with no OAuth fallback. Try these fixes in your `headers` or [`headersHelper`](#use-dynamic-headers-for-custom-authentication) configuration:
  * Check that the token is valid for the MCP endpoint
  * If you set the header from a `${VAR}` reference, check whether Claude Code [reads that variable as empty](#credential-variables-that-read-as-empty)
  * Remove the header to use the OAuth flow
* For a connector [delivered to a cloud session](#how-connectors-reach-claude-code), reconnect it at [claude.ai/customize/connectors](https://claude.ai/customize/connectors) when it needs authorizing again. The session uses the authorization you granted in claude.ai.

Claude Code also shows a startup notice when one or more configured servers need authentication, so you don't have to open `/mcp` to discover which servers need sign-in. The notice counts only servers you can sign in to from Claude Code. Before v2.1.218, it also counted [claude.ai connectors](#use-mcp-servers-from-claude-ai) that weren't connected in claude.ai, which you can connect only from claude.ai settings.

The notice announces each server once and leaves it out of the count at later launches until that server has connected and needs sign-in again. `/mcp` still lists every server that needs sign-in.

### Sign in to an MCP server from a session

To add Sentry's MCP server and sign in to it with OAuth, follow these steps:

**1. Add the server that requires authentication**

If you already added the `sentry` server in the [MCP quickstart](/docs/en/mcp-quickstart#connect-a-server-that-requires-sign-in), skip this step. Adding the same name at the same scope again fails with `MCP server sentry already exists in local config`.

In your shell, add the server:

```bash theme={null}
claude mcp add --transport http sentry https://mcp.sentry.dev/mcp
```

**2. Sign in from the /mcp menu**

At the Claude Code prompt, open your list of servers:

```text wrap theme={null}
/mcp
```

Then follow the steps in your browser to log in.

> [!TIP]
>
> Tips:
>
> * Authentication tokens are stored securely and refreshed automatically
> * If your browser doesn't open automatically, copy the provided URL and open it manually
> * If the browser redirect fails with a connection error after authenticating, paste the full callback URL from your browser's address bar into the URL prompt that appears in Claude Code

### Authenticate from the command line

The `claude mcp login <name>` command runs a configured server's OAuth flow directly from your shell, so you don't need to open the `/mcp` panel inside a session. For a claude.ai connector, follow [Authorize a connector again from your shell](/docs/en/remote-control#authorize-a-connector-again-from-your-shell).

```bash theme={null}
claude mcp login sentry
```

To clear stored credentials later, run `claude mcp logout <name>`.

`claude mcp login` detects when no local browser is available, such as during an SSH session or on Linux without a display server, and prints the authorization URL instead of trying to open a browser. Open the URL on your local machine, then paste the full redirect URL from your browser's address bar back at the prompt. The command needs an interactive terminal for the paste step, so connect with `ssh -t`. Pass `--no-browser` to force the URL prompt even when a local browser is detected.

```bash theme={null}
claude mcp login sentry --no-browser
```

### Sign in again after a server rejects your token

To sign in again to an OAuth server, run `/mcp`, select the server, and sign in from its menu.

When a server rejects your stored token with `401 Unauthorized`, Claude Code tries again:

* **Your stored login has a refresh token**: Claude Code refreshes the token and retries the request.
* **Your stored login has no refresh token**: Claude Code connects once without the token. If the server answers, its tools work while you're signed out, and the rejected token is deleted.

If the server rejects that attempt too, `/mcp` shows that the server needs authentication.

### Sign out of an MCP server

To sign out of a server, select it in `/mcp`, then select the **Clear authentication** option. Claude Code deletes the server's stored tokens. If the authorization server supports revocation, Claude Code also asks it to revoke them. If the service you signed in to lists the apps connected to your account, remove Claude Code there too.

To sign out of a claude.ai connector, disconnect it at [claude.ai/customize/connectors](https://claude.ai/customize/connectors).

### Use a fixed OAuth callback port

Some MCP servers require a specific redirect URI registered in advance. By default, Claude Code picks a random available port for the OAuth callback. Use `--callback-port` to fix the port so it matches a pre-registered redirect URI of the form `http://localhost:PORT/callback`. If sign-in on Claude Code v2.1.229 fails with a redirect URI mismatch, see the version note under [Use pre-configured OAuth credentials](#use-pre-configured-oauth-credentials).

You can use `--callback-port` on its own (with dynamic client registration) or together with `--client-id` (with pre-configured credentials).

```bash theme={null}
# Fixed callback port with dynamic client registration
claude mcp add --transport http \
  --callback-port 8080 \
  my-server https://mcp.example.com/mcp
```

### Use pre-configured OAuth credentials

Some MCP servers don't support automatic OAuth setup via Dynamic Client Registration. If you see an error like "Incompatible auth server: does not support dynamic client registration," the server requires pre-configured credentials. Claude Code also supports servers that use a Client ID Metadata Document (CIMD) instead of Dynamic Client Registration, and discovers these automatically. If automatic discovery fails, register an OAuth app through the server's developer portal first, then provide the credentials when adding the server.

**1. Register an OAuth app with the server**

Create an app through the server's developer portal and note your client ID and client secret.

If the registration form asks for a redirect URI, pick any available port and enter `http://localhost:PORT/callback` with that port. You'll use the same port in the next step.

In v2.1.229, Claude Code sent `http://127.0.0.1:PORT/callback` instead, and servers that exact-match the registered redirect URI rejected the sign-in with a redirect URI mismatch. Claude Code v2.1.231 restored the `localhost` form. To recover on v2.1.229, upgrade Claude Code, or temporarily add the `http://127.0.0.1:PORT/callback` form to the server's registered redirect URIs.

**2. Add the server with your credentials**

If you already added the server, run `claude mcp remove <name>` first.

The tabs cover both commands: `claude mcp add` takes your client ID and callback port as flags, and `claude mcp add-json` takes them in an `oauth` object. If you registered a redirect URI, set the callback port to the port in that URI.

> [tab] claude mcp add
>
> Use `--client-id` to pass your app's client ID. The `--client-secret` flag prompts for the secret with masked input:
>
> ```bash theme={null}
> claude mcp add --transport http \
>   --client-id your-client-id --client-secret --callback-port 8080 \
>   my-server https://mcp.example.com/mcp
> ```

> [tab] claude mcp add-json
>
> Include the `oauth` object in the JSON config and pass `--client-secret` as a separate flag:
>
> ```bash theme={null}
> claude mcp add-json my-server \
>   '{"type":"http","url":"https://mcp.example.com/mcp","oauth":{"clientId":"your-client-id","callbackPort":8080}}' \
>   --client-secret
> ```

> [tab] claude mcp add-json (callback port only)
>
> To fix only the callback port and let Claude Code register the client automatically, set `callbackPort` on its own:
>
> ```bash theme={null}
> claude mcp add-json my-server \
>   '{"type":"http","url":"https://mcp.example.com/mcp","oauth":{"callbackPort":8080}}'
> ```

> [tab] CI / env var
>
> Set the secret via environment variable to skip the interactive prompt:
>
> ```bash theme={null}
> MCP_CLIENT_SECRET=your-secret claude mcp add --transport http \
>   --client-id your-client-id --client-secret --callback-port 8080 \
>   my-server https://mcp.example.com/mcp
> ```

**3. Authenticate in Claude Code**

Run `/mcp` in Claude Code and follow the browser login flow.

> [!TIP]
>
> Tips:
>
> * The client secret is stored securely in your system keychain (macOS) or a credentials file, not in your config
> * You can set the client secret only when you add the server. When you authenticate with `claude mcp login` or from `/mcp`, Claude Code uses the stored secret and doesn't prompt for one or read `MCP_CLIENT_SECRET`
> * To add or change the secret later, remove the server with `claude mcp remove <name>`, then add it again with `--client-secret` and the same `--scope`
> * If the server uses a public OAuth client with no secret, use only `--client-id` without `--client-secret`
> * These flags only apply to HTTP and SSE transports
> * Use `claude mcp get <name>` to verify that OAuth credentials are configured for a server

### Override OAuth metadata discovery

Point Claude Code at a specific OAuth authorization server metadata URL to bypass the default discovery chain. Set `authServerMetadataUrl` when the MCP server's standard endpoints error, or when you want to route discovery through an internal proxy. By default, Claude Code first checks RFC 9728 Protected Resource Metadata at `/.well-known/oauth-protected-resource`, then falls back to RFC 8414 authorization server metadata at `/.well-known/oauth-authorization-server`.

Set `authServerMetadataUrl` in the `oauth` object of your server's config in `.mcp.json`:

```json theme={null}
{
  "mcpServers": {
    "my-server": {
      "type": "http",
      "url": "https://mcp.example.com/mcp",
      "oauth": {
        "authServerMetadataUrl": "https://auth.example.com/.well-known/openid-configuration"
      }
    }
  }
}
```

The URL must use `https://`. The metadata URL's `scopes_supported` overrides the scopes the upstream server advertises.

A custom server that returns a `WWW-Authenticate` header pointing to its authorization server gets the same automatic discovery as any other remote server.

### Restrict OAuth scopes

Set `oauth.scopes` to pin the scopes Claude Code requests during the authorization flow. This is the supported way to restrict an MCP server to an approved subset when the upstream authorization server advertises more scopes than you want to grant. The value is a single space-separated string, matching the `scope` parameter format in RFC 6749 §3.3.

```json theme={null}
{
  "mcpServers": {
    "slack": {
      "type": "http",
      "url": "https://mcp.slack.com/mcp",
      "oauth": {
        "scopes": "channels:read chat:write search:read"
      }
    }
  }
}
```

`oauth.scopes` takes precedence over both `authServerMetadataUrl` and the scopes the server discovers at `/.well-known`. Leave it unset to let the MCP server determine the requested scope set.

When `oauth.scopes` isn't set, Claude Code doesn't request the full `scopes_supported` catalog from automatically discovered authorization server metadata. Metadata fetched from a configured `authServerMetadataUrl` still supplies its `scopes_supported` as the requested scopes.

If the authorization server advertises `offline_access` in `scopes_supported`, Claude Code appends it to the pinned scopes so the access token can be refreshed without a new browser sign-in.

#### Add a scope the server asks for

If the server later returns a 403 `insufficient_scope` for a tool call, the call can fail with a [`needs additional permissions`](/docs/en/errors#mcp-server-needs-you-to-sign-in-again) message that names the scope the server asks for. The server then shows as needing authentication in `/mcp`.

If you set [`oauth.scopes`](#restrict-oauth-scopes), Claude Code requests that list when you authenticate. To get a scope that's missing from the list, follow these steps:

1. Add the scope to `oauth.scopes`.
2. Restart Claude Code.
3. Run `/mcp` and authenticate the server again.

### Use OAuth with a server behind an authenticating proxy

If your MCP server uses OAuth behind a proxy or gateway that requires a header, such as `X-API-Key`, sign-in fails when the OAuth requests arrive without that header. Signing in through the proxy requires Claude Code v2.1.299 or later. Configure the header, then sign in:

* **The proxy's header**: pass it with [`--header`](#option-1-add-a-remote-http-server), the [`headers`](#example-with-variable-expansion) field, or a [`headersHelper`](#use-dynamic-headers-for-custom-authentication), under the name the proxy reads. If [managed MCP](/docs/en/managed-mcp) or a [plugin](#plugin-provided-mcp-servers) supplies the server, ask your administrator or the plugin's author to add the header.
* **The OAuth sign-in**: keep `Authorization` out of the configured headers, then sign in with `claude mcp login <name>` in your shell. If you configure an `Authorization` header, Claude Code uses it as the server's credential and doesn't fall back to OAuth for that server.

Claude Code adds the configured headers except `Authorization` to the sign-in, token refresh, and token revocation requests it sends to the server's origin. The server's origin is the scheme, host, and port in its `url`.

After you configure the header, a gateway can still stop sign-in at these points:

* **The authorization page**: you sign in on this page in your browser, which doesn't send the configured headers. If you see the gateway's error instead of the page, ask whoever runs the gateway to let the page through without the header.
* **An authorization server on another origin**: if a gateway in front of that server requires the header too, sign-in fails there. Ask whoever runs that gateway to let OAuth requests through without the header.

### Use dynamic headers for custom authentication

When authentication such as Kerberos, short-lived tokens, or internal SSO needs headers generated at connection time, set the server's `headersHelper` to a command. Claude Code runs it when connecting and merges its output into the headers it sends. This example uses a script:

```json theme={null}
{
  "mcpServers": {
    "internal-api": {
      "type": "http",
      "url": "https://mcp.internal.example.com",
      "headersHelper": "/opt/bin/get-mcp-auth-headers.sh"
    }
  }
}
```

The command can also be inline:

```json theme={null}
{
  "mcpServers": {
    "internal-api": {
      "type": "http",
      "url": "https://mcp.internal.example.com",
      "headersHelper": "echo '{\"Authorization\": \"Bearer '\"$(get-token)\"'\"}'"
    }
  }
}
```

**Requirements:**

* The command must write a JSON object of string key-value pairs to stdout
* Claude Code runs the command in a shell and gives up on it after 10 seconds
* Claude Code picks the command's working directory by [where you configured the server](#where-the-helper-runs), so give the script as an absolute path or put it on `PATH`
* Dynamic headers override any static `headers` with the same name

Claude Code runs the helper fresh on each connection, at session start and on reconnect, once the [trust rule for project and local-scope servers](#trust-a-folder-before-its-headershelper-runs) lets it run. It doesn't cache the result, so your script is responsible for any token reuse.

If a tool call returns `401 Unauthorized` or `403 Forbidden`, Claude Code automatically re-runs the helper under the same rule, reconnects with the fresh headers, and retries the call once. Claude Code marks the server as needing authentication in `/mcp` only if that retry also fails.

When the helper's output includes an `Authorization` header, Claude Code uses that credential as the server's authentication and doesn't fall back to OAuth for the server.

If the server rejects the helper's credential while connecting, Claude Code reports the connection as failed rather than marking the server as needing authentication. Fix the credential your helper returns, then reconnect from `/mcp` to re-run the helper.

Claude Code sets these environment variables when executing the helper:

| Variable | Value |
| :- | :- |
| `CLAUDE_CODE_MCP_SERVER_NAME` | the name of the MCP server |
| `CLAUDE_CODE_MCP_SERVER_URL` | the URL of the MCP server |
| `CLAUDE_PLUGIN_ROOT` | the plugin's root directory. Set only when a [plugin](/docs/en/plugins/components#mcp-servers) provides the server |

Use these to write a single helper script that serves multiple MCP servers.

A plugin-provided `headersHelper` can't reference the plugin's [`${user_config.*}`](/docs/en/plugins/manifest-reference#user-configuration) values, because the command runs through a shell. Claude Code reports the server as misconfigured with an [error](/docs/en/errors#plugin-command-references-user-config) and doesn't substitute the value. Put `${user_config.KEY}` in the server's `headers` field instead, which isn't shell-parsed, or have the helper script read the value from a config file. Before v2.1.207, `headersHelper` substituted `${user_config.*}` values.

#### Where the helper runs

Claude Code picks the `headersHelper` command's working directory from the configuration that declares the server. A `cd` that Claude runs in Bash doesn't move it, and [`/cd`](/docs/en/permissions#move-the-session-to-another-directory) moves it only for servers that run from the session's primary working directory. Each row below gives the directory that a relative path in your `headersHelper` command resolves against.

| Where you configured the server | Working directory |
| :- | :- |
| A [plugin](/docs/en/plugins/components#mcp-servers) | The plugin's root directory |
| A project `.mcp.json` or a [local-scope](#local-scope) server | The project directory the server is declared in |
| An agent file in your project, a server from the SDK's `mcpServers` option or `setMcpServers()` method, or [`--mcp-config`](/docs/en/cli-reference) | The session's [primary working directory](/docs/en/permissions#working-directories), until Claude enters a [worktree](/docs/en/worktrees) mid-session. If your sessions enter worktrees, use an absolute path in the command |
| [User scope](#user-scope), [managed MCP](/docs/en/managed-mcp), a [claude.ai connector](#use-mcp-servers-from-claude-ai), or an agent file from outside your project, including one from an `--add-dir` directory | Your configuration directory, `~/.claude` unless you set [`CLAUDE_CONFIG_DIR`](/docs/en/env-vars) |

Before v2.1.238, Claude Code also ran the helpers of user-scope, managed, and claude.ai connector servers, and of agent files from outside your project, from the directory you started it in.

#### Which variables a helper can read

A `headersHelper` that a repository or plugin supplies is a command you didn't write, so Claude Code runs it without the credential variables from your environment, such as `ANTHROPIC_API_KEY`. Where you configured the server decides whether this applies:

* **Removed**: a server in a project `.mcp.json` or in a plugin, and an inline server in an agent file from your project or from an `--add-dir` directory
* **Not removed**: a server at [user](#user-scope) or [local scope](#local-scope), in [managed MCP](/docs/en/managed-mcp), from a [claude.ai connector](#use-mcp-servers-from-claude-ai), or supplied by the SDK or [`--mcp-config`](/docs/en/cli-reference), and an inline server in an agent file from `~/.claude/agents/`, from managed settings, or passed with `--agents`

Apart from Git's `GIT_CONFIG_KEY_<n>` variables, Claude Code removes every variable from your environment whose name looks like a credential, such as a name with `TOKEN`, `SECRET`, `PASSWORD`, `KEY`, or `AUTH` in it in either letter case, so `ANTHROPIC_API_KEY` and `MY_REGISTRY_TOKEN` are both removed. Claude Code also removes a fixed list of credential variables whose names don't follow that pattern, such as `ANTHROPIC_CUSTOM_HEADERS`.

When this applies to your helper, have the script read its credential from a file or a credential store. If the server's `url` [carries the live value of one of these variables](#environment-variable-expansion-in-mcp-json), such as `MY_REGISTRY_TOKEN`, the `CLAUDE_CODE_MCP_SERVER_URL` value the helper receives has that part replaced with `REDACTED` as well.

#### Trust a folder before its headersHelper runs

Claude Code executes a `headersHelper` as an arbitrary shell command. For a server in a project `.mcp.json` or at [local scope](#local-scope), it runs the helper only after you accept the [trust dialog](/docs/en/permissions#project-allow-rules-and-workspace-trust) for the project directory the server is declared in. Before v2.1.238, a `claude -p` or SDK session ran these helpers without checking trust, and an interactive session ran them once you had trusted a parent folder.

* **Trust that doesn't count**: a parent folder's trust, and the automatic trust a `claude -p` or SDK session gets for [hooks in settings files](/docs/en/permissions#what-runs-before-you-trust-a-folder)
* **Until you trust the folder**: Claude Code connects the server with its static `headers` alone. In a `claude -p` or SDK session it also prints one [`headersHelper not run`](/docs/en/errors#headershelper-not-run) line per server to stderr, telling you how to grant the trust.
* **Trust without a dialog**: set `projects["<path>"].hasTrustDialogAccepted` to `true` in `~/.claude.json`. `<path>` is the folder [Project allow rules and workspace trust](/docs/en/permissions#project-allow-rules-and-workspace-trust) says Claude Code keys the trust on.

Claude Code applies the same rule to a server declared inline in an [agent file](/docs/en/sub-agents#scope-mcp-servers-to-a-subagent), checking where that agent file came from: your project, for a file in its `.claude/agents/` directory, or an `--add-dir` directory. Until you [trust that project or directory itself](/docs/en/permissions#what-runs-before-you-trust-a-folder), Claude Code doesn't load the server at all, so its helper never runs either.

## Add MCP servers from JSON configuration

If you have a JSON configuration for an MCP server, you can add it directly:

**1. Add an MCP server from JSON**

```bash theme={null}
# Basic syntax
claude mcp add-json <name> '<json>'

# Example: Adding an HTTP server with JSON configuration
claude mcp add-json weather-api '{"type":"http","url":"https://api.weather.com/mcp","headers":{"Authorization":"Bearer token"}}'

# Example: Adding a stdio server with JSON configuration
claude mcp add-json local-weather '{"type":"stdio","command":"/path/to/weather-cli","args":["--api-key","abc123"],"env":{"CACHE_DIR":"/tmp"}}'

# Example: Adding an HTTP server with pre-configured OAuth credentials
claude mcp add-json my-server '{"type":"http","url":"https://mcp.example.com/mcp","oauth":{"clientId":"your-client-id","callbackPort":8080}}' --client-secret
```

**2. Verify the server was added**

```bash theme={null}
claude mcp get weather-api
```

> [!TIP]
>
> Tips:
>
> * Make sure the JSON is properly escaped in your shell
> * To pipe the JSON in, pass `-` in its place: `cat server.json | claude mcp add-json <name> -`. Run the command outside a Claude Code session. Requires Claude Code v2.1.327 or later.
> * The JSON must conform to the MCP server configuration schema
> * You can use `--scope user` to add the server to your user configuration instead of the project-specific one

## Import MCP servers from Claude Desktop

If you've already configured MCP servers in Claude Desktop, you can import them:

**1. Import servers from Claude Desktop**

```bash theme={null}
# Basic syntax
claude mcp add-from-claude-desktop
```

**2. Select which servers to import**

After running the command, you'll see an interactive dialog that allows you to select which servers you want to import.

**3. Verify the servers were imported**

```bash theme={null}
claude mcp list
```

Server names added through `claude mcp` commands can contain only letters, numbers, hyphens, and underscores. Claude Desktop doesn't apply that restriction, so a Claude Desktop server whose name contains any other character, such as a space, can't be imported. The import reports each name it rejects and still imports the other servers you selected.

> [!TIP]
>
> Tips:
>
> * This feature only works on macOS and Windows Subsystem for Linux (WSL)
> * It reads the Claude Desktop configuration file from its standard location on those platforms
> * Use the `--scope user` flag to add servers to your user configuration
> * Imported servers keep the same names as in Claude Desktop when the name contains only letters, numbers, hyphens, and underscores. Claude Code reports a server whose name contains any other character and skips it
> * If servers with the same names already exist, they get a numerical suffix (for example, `server_1`)

## Use MCP servers from claude.ai

If you've logged into Claude Code with a [claude.ai](https://claude.ai) account, MCP servers you've added in claude.ai, known as [connectors](https://claude.com/docs/connectors), are automatically available in Claude Code:

**1. Configure MCP servers in claude.ai**

Add servers at [claude.ai/customize/connectors](https://claude.ai/customize/connectors). On Team and Enterprise plans, [an Owner can add servers](https://claude.com/docs/connectors/custom/add-unlisted) for the organization. To start from your terminal, see [Add a connector from your terminal](#add-a-connector-from-your-terminal).

**2. Authenticate the MCP server**

Complete any required authentication steps in claude.ai.

**3. View and manage servers in Claude Code**

In Claude Code, use the command:

```text wrap theme={null}
/mcp
```

Servers from claude.ai appear in the list with indicators showing they come from claude.ai.

Anthropic also provides some connectors itself, without you or an Owner adding them. On accounts where [Claude Docs](/docs/en/artifacts#write-a-document-with-claude-docs) is available, `/mcp` lists `claude.ai Claude Docs` with no setup, and Claude uses it when you ask for a document meant for other people. To turn off only this connector, see [Disable claude.ai connectors](#disable-claude-ai-connectors).

Claude Code marks a connector `managed` in `/mcp` and in the [`/plugin`](/docs/en/plugins/install) manager when your organization manages its authentication in claude.ai. Managed status doesn't change how Claude Code connects to the connector or applies your organization's [tool controls](#organization-controls-on-connector-tools).

Connectors you have never signed in to are collapsed behind a `Show unused connectors` row at the end of the claude.ai section, so an organization-provisioned list doesn't fill the panel. Select the row to expand them. A connector you signed in to before stays visible even when it currently needs re-authentication.

Connectors from claude.ai are fetched only when your active [authentication method](/docs/en/authentication#authentication-precedence) is a claude.ai subscription login. They aren't loaded, even if you previously ran `/login`, when:

* `ANTHROPIC_API_KEY`, `ANTHROPIC_AUTH_TOKEN`, or `apiKeyHelper` is active
* A third-party provider such as Amazon Bedrock or Google Cloud's Agent Platform is active
* `ANTHROPIC_PROFILE`, the federation variables, or an active [Anthropic profile](/docs/en/authentication#anthropic-profiles-and-federation-credentials) supplies the credential
* `CLAUDE_CODE_OAUTH_TOKEN` holds a token from [`claude setup-token`](/docs/en/authentication#generate-a-long-lived-token)

If `/mcp` doesn't list a connector you added, run `/status` to confirm which authentication method is active. Unset that environment variable, remove the `apiKeyHelper` setting, or [switch off the profile](/docs/en/authentication#stop-using-an-anthropic-profile-or-federation-credentials), then run `/login` to select your claude.ai account.

If a temporary network problem keeps the connector list from loading when your session starts, Claude Code retries the fetch up to three times in the background, and the connectors appear once a retry succeeds. If they still haven't appeared, restart Claude Code to fetch the list again.

If `/mcp` shows a connector as `session token rejected`, or its detail view shows [`claude.ai rejected the session token`](/docs/en/errors#claude-ai-rejected-the-session-token), claude.ai rejected the token from your Claude Code login. Authorizing the connector again doesn't clear this state, because the connector's own authorization in claude.ai isn't what was rejected. To clear it:

1. Run `/login` to sign in again.
2. Reconnect the connector from `/mcp`.

A server you've added in Claude Code takes [precedence](#scope-hierarchy-and-precedence) over a claude.ai connector that points at the same URL. When this happens, `/mcp` lists the connector as hidden and shows how to remove the duplicate if you'd rather use the connector.

To use the Anthropic-hosted Microsoft 365, Gmail, or Google Calendar connector, connect it at [claude.ai/customize/connectors](https://claude.ai/customize/connectors). If you add the connector's URL with `claude mcp add` or in `.mcp.json` and try to sign in, you see [`is Anthropic-hosted and doesn't support local OAuth`](/docs/en/errors#anthropic-hosted-and-doesnt-support-local-oauth).

After you remove your entry with `claude mcp remove <name>` and connect the service on claude.ai, the connector appears in Claude Code automatically.

### Add a connector from your terminal

To add a remote MCP server to your claude.ai account as a connector, run `claude mcp add --web` with a name you choose and the server's `https://` address. This requires a claude.ai login and Claude Code v2.1.330 or later on a Pro, Max, or Ultra plan. On a Team or Enterprise plan, it requires v2.1.332 or later.

The connector lives on your claude.ai account, so your Claude Code configuration doesn't change. To add the server there instead, or to set a scope, headers, or OAuth options, use [`claude mcp add --transport http`](#option-1-add-a-remote-http-server).

> [!NOTE]
>
> On a Team or Enterprise plan, run the command in step 1, then use [Add a connector on a Team or Enterprise plan](#add-a-connector-on-a-team-or-enterprise-plan) in place of step 2.

**1. Run the command**

Run the command, and put the address in quotes if it has a `?` or `&` so your shell passes it whole.

For example, to add the Notion server:

```bash theme={null}
claude mcp add --web notion https://mcp.notion.com/mcp
```

Claude Code usually opens claude.ai in your browser. If no browser opens, such as over SSH, visit the link the command prints. Use the same account and organization on claude.ai that Claude Code is signed in to. The command prints them when it has them.

In two cases the command ends without waiting, and both are normal:

* **The command says `already connected` or `needs no sign-in from you`**: no browser opens. Go to step 4.
* **Claude ran the command for you, you piped the command's input or output, or you're in a [cloud session](/docs/en/claude-code-on-the-web)**: the command prints the link and what to click, then exits. Do step 2, then go to step 4.

**2. Finish on claude.ai**

The command prints which of these to do on claude.ai:

* **Click Connect**: the address matches a [verified listing](https://claude.com/docs/connectors/verification) in the [Anthropic Directory](https://claude.ai/directory). The connector takes the listing's name, not the name you typed.
* **Add the connector, then connect it**: Claude Code didn't match the address to a verified listing. On the form that opens, check the name and address, and make sure you trust the server before you add it.
* **Finish connecting**: a connector at that address is already on your account. Sign in on the page that opens, or connect it at [claude.ai/customize/connectors](https://claude.ai/customize/connectors). If the page shows no Connect and the command is still waiting, press Enter to check whether the server works without a sign-in.

**3. Wait for the command to finish**

The command checks claude.ai while you work and ends by itself once the connector is connected. To check right away, press Enter.

The wait lasts up to 10 minutes. If you need longer, finish on claude.ai and run the command again.

**4. Load the connector's tools**

In an open session, run `/reload-plugins`, which also reloads connectors. Or start a new session. Then run `/mcp` to check that the connector is listed.

To stop using a connector in Claude Code, see [Disable claude.ai connectors](#disable-claude-ai-connectors). To remove it from your account, go to [claude.ai/customize/connectors](https://claude.ai/customize/connectors). You can't remove a connector with `claude mcp remove`.

#### Add a connector on a Team or Enterprise plan

On a Team or Enterprise plan, an Owner can add connectors for the organization, and members connect them. When you run `claude mcp add --web`, Claude Code checks the address against your organization's connectors and the connector directory. Follow the case that matches, in place of [step 2](#add-a-connector-from-your-terminal):

* **A connector your organization added at that address**: sign in on the page that opens, or connect it at [claude.ai/customize/connectors](https://claude.ai/customize/connectors). Then continue from [step 3](#add-a-connector-from-your-terminal).
* **A verified listing your organization hasn't added**: claude.ai shows a **Request** button or a note on who can add it. If you can add connectors, add and connect it from the listing, then continue from [step 3](#add-a-connector-from-your-terminal). Otherwise, click **Request** or ask an Owner. If the command is still waiting, press Enter, and it ends with `claude.ai doesn't list`. Run it again once your organization has added it.
* **Any other address, or the message `Claude Code couldn't check this address`**: the command stops. Look for the connector at [claude.ai/customize/connectors](https://claude.ai/customize/connectors). If it's there, connect it, then run `/reload-plugins` in an open session or start a new one. If it isn't, ask an Owner to add it in [**Organization settings > Connectors**](https://claude.ai/admin-settings/connectors) on claude.ai, or add it there if you can. Then run the command again.

#### Messages from `claude mcp add --web`

Each row quotes part of a message.

The command stops at the message unless the row says it continues:

| Message | What to do |
| :- | :- |
| `--web isn't available with` or `--web is off here` | `--web` needs [feature-flag fetching](/docs/en/env-vars#features-that-need-feature-flag-fetching). If you turned fetching off, turn it back on. Otherwise, such as on a [third-party provider](/docs/en/third-party-integrations) or a [Claude apps gateway](/docs/en/claude-apps-gateway), add the server to your Claude Code configuration with `--transport http`. |
| `--web isn't available yet` | Check that your version and plan [support the command](#add-a-connector-from-your-terminal), then try again: the check for your plan may not have finished. If the message stays, add the server to your Claude Code configuration with `--transport http`. On a Team or Enterprise plan, you can instead follow the **Any other address** case under [Add a connector on a Team or Enterprise plan](#add-a-connector-on-a-team-or-enterprise-plan). |
| `--web takes only a name and an https address` | Remove the options the message names, or drop `--web` and use `--transport http` |
| `The name must be 1 to 128 characters` | Change the name to meet the limits the message lists |
| `--web needs a name, then an https:// address` | Give the name first, then the full address with `https://`: `claude mcp add --web <name> <url>` |
| `--web needs an https:// address` | Change the address. For an `http://` server, use `--transport http`. |
| `--web needs the host name in ASCII` | Change the address to use the host name the message shows |
| `claude.ai connectors connect from Anthropic's servers` | Add the server to your Claude Code configuration with `--transport http` |
| `That address looks like it has a secret` | Remove the secret and try again, or use [claude.ai/customize/connectors](https://claude.ai/customize/connectors) as the message says |
| `Claude Code didn't find that address` or `Claude Code couldn't check this address` | Follow the **Any other address** case under [Add a connector on a Team or Enterprise plan](#add-a-connector-on-a-team-or-enterprise-plan) |
| `Claude Code couldn't reach claude.ai` | Try again. If it keeps failing, check your network connection. |
| `Claude Code couldn't read your claude.ai connectors` | Check that [a claude.ai login is active](#use-mcp-servers-from-claude-ai), that [connectors aren't turned off](#disable-claude-ai-connectors), that [`CLAUDE_CODE_SAFE_MODE`](/docs/en/env-vars#variables) isn't set, and that your network allows claude.ai |
| `Your organization manages this computer's MCP servers` | Ask your administrator to add the server to the [managed configuration](/docs/en/managed-mcp) |
| `Your MCP settings or your organization's policy don't allow` | Check [`deniedMcpServers` and `allowedMcpServers`](/docs/en/managed-mcp#policy-based-control-with-allowlists-and-denylists), or ask your administrator |
| `A connector at that address is on your claude.ai account, but Claude Code can't use it` | Run `/mcp` in the project where you ran the command and turn the connector on. If your MCP settings or your organization's policy block it, check `deniedMcpServers` and `allowedMcpServers`, or ask your administrator. |
| `turned off by your organization's connector settings` | Ask an Owner for access to the connector |
| `Stopped waiting after 10 minutes` | Do what the rest of the message says |
| `claude.ai doesn't list` | Run the command again once your organization has added the connector |
| `works without a sign-in, but claude.ai hasn't marked it as connected` | Claude Code won't load the connector's tools. Add the server to your Claude Code configuration with `--transport http`. |
| `claude.ai didn't say whether` | Check at [claude.ai/customize/connectors](https://claude.ai/customize/connectors) that the connector is connected, then run `/reload-plugins` |
| `Claude Code can't tell if` | Check at [claude.ai/customize/connectors](https://claude.ai/customize/connectors) that the connector is connected, then run `/reload-plugins` |
| `Claude Code couldn't check the claude.ai connector directory` | The command continues. The command prints a link that opens the custom connector form, even for a server listed in the directory. Check the name and address before you add it. |
| `Your claude.ai account already has a connector` | The command continues. If claude.ai says the address is already added, connect that connector instead. |
| `MCP server has the same address` | The command continues. Interactive sessions keep using the server in your Claude Code configuration, so to use the connector, remove that server or [turn it off](#disable-a-server-without-removing-it). |
| `isn't connected yet` | Unless the message starts `Stopped waiting`, the command continues. Finish on claude.ai with the account and organization Claude Code is signed in to. |
| `Couldn't check with claude.ai` | Unless the message starts `Stopped waiting`, the command continues and keeps trying. If it keeps failing, check your network or run `claude auth login`, then run the command again. |
| `Claude Code can't read your claude.ai connectors, so it won't check again` | The command continues but stops checking. Press Enter to try again. If that fails too, run `claude auth login`, then run the command again. |
| `Claude Code can't tell yet whether` | The command continues. When you've finished on claude.ai, press Enter. |

### How connectors reach Claude Code

This table shows how claude.ai connectors reach each kind of session and which settings control them there. For the desktop app's WSL sessions, see [If the terminal or connectors are unavailable](/docs/en/desktop-wsl#check-for-the-terminal-and-connectors).

| Where the session runs | How connectors arrive | What governs them |
| :- | :- | :- |
| Terminal, [VS Code](/docs/en/vs-code), [JetBrains](/docs/en/jetbrains), and [Agent SDK](/docs/en/agent-sdk/claude-code-features) sessions | Claude Code fetches them from claude.ai | The settings in this section and [managed MCP configuration](/docs/en/managed-mcp) |
| [Cloud sessions](/docs/en/claude-code-on-the-web) | The cloud host passes them in | Your claude.ai organization settings, plus the [allowlist and denylist](/docs/en/managed-mcp#policy-based-control-with-allowlists-and-denylists) settings that reach the session and any `managed-mcp.json` on the host that runs it |
| The [desktop app](/docs/en/desktop)'s local and SSH sessions | The desktop app delivers them in-process | `blocked` entries in your organization's [connector tool controls](#organization-controls-on-connector-tools), and [`disableClaudeAiConnectors`](#disable-claude-ai-connectors) in managed settings |

In cloud sessions, an allowlist or denylist entry for a connector's URL may not match, because the cloud host can pass the connector in under a different URL. To block connectors there, set an [allowlist limited to managed settings](/docs/en/managed-mcp#restrict-the-allowlist-to-managed-settings-only) that lists only your own servers by `serverUrl` or `serverCommand`, for example in [server-managed settings](/docs/en/server-managed-settings).

In the desktop app's local and SSH sessions, the allowlist and `managed-mcp.json` don't filter connectors. On Claude Desktop v19.9903.0 or later, a denylist entry in managed settings can block a connector there.

### Organization controls on connector tools

Your organization can set per-tool controls on [claude.ai connectors](https://claude.com/docs/connectors). Claude Code reads these settings at startup and enforces them locally, except in the desktop app's [local and SSH sessions](#how-connectors-reach-claude-code). There, the desktop app withholds `blocked` tools before it delivers a connector, and the `ask` setting doesn't reach Claude Code, so it applies the session's ordinary [permission rules](/docs/en/permissions) to those tools instead of prompting on every call. In sessions where Claude Code fetches connectors itself, run `/mcp` to see which setting applies to each tool on a connector.

* **Tool set to `ask`**: Claude Code prompts on every call Claude makes, with the reason `Your organization requires approval for this tool`. The prompt appears even in `acceptEdits`, `auto`, and `bypassPermissions` [permission modes](/docs/en/permissions#permission-modes). In the terminal, you can't save your choice. Matching [allow rules](/docs/en/permissions) don't skip the prompt. In `dontAsk` mode, or a `-p` run with nothing to answer the prompt, Claude Code denies the call instead.
* **Tool set to `blocked`**: Claude Code filters the tool out before Claude sees it, so it doesn't appear in Claude's tool list. In sessions where Claude Code fetches connectors itself, the `/mcp` tool list still shows the tool, marked `turned off by your organization`.

If a tool is set to `ask`, a [cloud scheduled task](/docs/en/routines#permission-prompts-during-a-run) can run without that tool instead of waiting for approval.

The desktop app and claude.ai chat apply the same `blocked` setting, so Claude can't use a blocked tool there either, and you can't withhold a tool from the desktop app's sessions while keeping it available in chat. The desktop app skips a connector whose tools are all blocked.

### Send files to a connector

To send a file from your computer to a connector that supports file transfers, ask Claude and name the file:

```text wrap theme={null}
Attach ./reports/q3-summary.pdf to the ticket I opened today
```

Approve the [permission prompt](#approve-files-sent-to-a-connector) if one appears.

#### File transfer requirements

File transfers are in beta and have these requirements:

* **Session**: an interactive local session you start in the terminal or [VS Code](/docs/en/vs-code)
* **Version**: Claude Code v2.1.333 or later
* **Settings**: [feature-flag fetching](/docs/en/env-vars#features-that-need-feature-flag-fetching) on, [Code Mode](/docs/en/code-mode) off, and no custom `ANTHROPIC_BASE_URL` value
* **Connector**: one added in claude.ai from the [Anthropic Directory](https://claude.ai/directory). Google Drive, Gmail, and Microsoft 365 use their own file tools instead.
* **File size**: up to 499 MiB

On Team and Enterprise plans, also ask an [Owner](/docs/en/server-managed-settings#access-control) to turn on the **File uploads to connectors** setting at [**Organization settings > Connectors**](https://claude.ai/admin-settings/connectors). If the Owner can't turn the setting on, see [which organizations can't use file transfers](https://support.claude.com/en/articles/18534325-send-files-to-connected-apps-and-save-files-from-them#h_b21b85d4ad). An Owner can't block uploads to Google Drive, Gmail, or Microsoft 365 with this setting.

#### Approve files sent to a connector

You see a permission prompt before the first file transfer from your computer to each connector other than Google Drive, Gmail, and Microsoft 365, even in auto or `bypassPermissions` mode. In `dontAsk` mode, that transfer fails, so approve it in another permission mode.

Any other file you send can go without a prompt, as your permission mode and [rules](/docs/en/permissions#manage-permissions) allow. That includes files sent in later sessions on the same computer, and every upload to Google Drive, Gmail, and Microsoft 365.

### Disable claude.ai connectors

To turn off the claude.ai connectors that Claude Code [fetches itself](#how-connectors-reach-claude-code), set the [`disableClaudeAiConnectors`](/docs/en/settings-reference#disableclaudeaiconnectors) setting to `true` in any settings scope:

```json theme={null}
{
  "disableClaudeAiConnectors": true
}
```

You can also set the `ENABLE_CLAUDEAI_MCP_SERVERS` environment variable to `false`, which has the same effect for the current shell session:

```bash theme={null}
ENABLE_CLAUDEAI_MCP_SERVERS=false claude
```

Connectors a cloud host delivers stay on when you set `disableClaudeAiConnectors`. In the desktop app's local and SSH sessions, the setting applies only from the [managed settings that reach that session](/docs/en/desktop#managed-settings), and requires Claude Desktop v6.6395.0 or later. Some connectors that Anthropic adds with no sign-in, such as Claude Docs, stay on in these sessions.

To block individual connectors that Claude Code fetches, add them to the [`deniedMcpServers`](/docs/en/managed-mcp#how-servername-entries-match) list. You can also run `/mcp` to toggle any connector Claude Code fetches on or off for the current project only.

## Use Claude Code as an MCP server

You can use Claude Code itself as an MCP server that other applications can connect to:

```bash theme={null}
# Start Claude as a stdio MCP server
claude mcp serve
```

The command keeps running in your terminal while it waits for a client to connect over stdin and stdout.

> [!WARNING]
>
> This MCP server only exposes Claude Code's tools to your MCP client, so your own client is responsible for implementing user confirmation for individual tool calls.

To use the server in Claude Desktop, add this configuration to `claude_desktop_config.json`:

```json theme={null}
{
  "mcpServers": {
    "claude-code": {
      "type": "stdio",
      "command": "claude",
      "args": ["mcp", "serve"],
      "env": {}
    }
  }
}
```

### Fix `spawn claude ENOENT` in an MCP client

If your MCP client can't find the `claude` command and shows an error such as `spawn claude ENOENT`, give the client the full path to the Claude Code executable.

On macOS or Linux, find the path with this shell command:

```bash theme={null}
which claude
```

Then set the `command` field in your configuration to the full path:

```json theme={null}
{
  "mcpServers": {
    "claude-code": {
      "type": "stdio",
      "command": "/full/path/to/claude",
      "args": ["mcp", "serve"],
      "env": {}
    }
  }
}
```

### Read a background command's output as an MCP client

A `backgroundOutputPath` field in a Bash or PowerShell result from `claude mcp serve` means the call left its command running [in the background](/docs/en/tools-reference#background-commands). A command runs in the background when your client sets `run_in_background: true` on the call. A foreground command can also [move to the background](/docs/en/tools-reference#foreground-commands-that-move-to-the-background) when it reaches its timeout.

The field is in the result's JSON text and holds the path of the command's output file.

* **To read the output so far**: open the file at that path from your client, or pass the path as `file_path` to the server's [`Read`](/docs/en/tools-reference#read-tool-behavior) tool
* **To tell when the command has finished**: append an `echo` of a fixed string to the `command` value, as in `npm test; echo DONE`. The command has finished once that string appears in the file. Without the string, nothing marks the end, because Claude Code adds no closing line to the file and doesn't notify your client.
* **To read the end of long output**: `Read` with only `file_path` returns the [first page](/docs/en/tools-reference#large-files), or fails when the file exceeds the size limit. Pass `offset` and `limit` as well, which works at any file size:
  1. Call `Read` with `offset` and `limit` both set to `1`, and take `totalLines` from the result
  2. Call `Read` again with `offset` set to `totalLines` minus nine and `limit` set to `10`
  3. Look for your `echo` string in the last ten lines, which the second call returns

The `backgroundOutputPath` field requires Claude Code v2.1.295 or later.

## MCP output limits and warnings

When MCP tools produce large outputs, Claude Code helps manage the token usage to prevent overwhelming your conversation context:

* **Output warning threshold**: the [transcript viewer](/docs/en/interactive-mode#transcript-viewer) displays a warning when any MCP tool output exceeds a fixed 10,000 tokens
* **Configurable limit**: you can adjust the maximum allowed MCP output tokens using the `MAX_MCP_OUTPUT_TOKENS` environment variable
* **Default limit**: the default maximum is 25,000 tokens
* **Scope**: the environment variable applies to tools that don't declare their own limit. Tools that set [`anthropic/maxResultSizeChars`](#raise-the-limit-for-a-specific-tool) use that value instead for text content, regardless of what `MAX_MCP_OUTPUT_TOKENS` is set to. Tools that return image data are still subject to `MAX_MCP_OUTPUT_TOKENS`
* **Over the limit**: when a successful result with no image content exceeds the token limit, Claude Code saves it to a file and replaces it in the conversation with a message that names the file path, so Claude reads the file when it needs the content. The file goes in the session's `tool-results` directory under [`~/.claude/projects/`](/docs/en/claude-directory#cleaned-up-automatically).
* **Response size from HTTP and SSE servers**: when a response from an [HTTP](#option-1-add-a-remote-http-server) or [SSE](#option-2-add-a-remote-sse-server) server passes 16 MiB, Claude Code stops reading it and the request fails. The limit applies after decompression to one JSON response body or one event of an event stream. If you maintain the server, return less data per response to stay under the limit, for example by paginating results
* **Message size from WebSocket servers**: when a [WebSocket](#option-4-add-a-remote-websocket-server) server sends one message over 16 MiB, Claude Code [closes the connection](#mid-session-drops-of-a-remote-server), and calls in progress on that server fail. If you maintain the server, return less data per message to stay under the limit

A call that Claude Code has [moved to a background task](#automatic-backgrounding-of-long-tool-calls) reports its result through the task notification. Two more limits apply to a call that completes in the foreground:

* **Character limit for text results**: for a tool that doesn't declare [`anthropic/maxResultSizeChars`](#raise-the-limit-for-a-specific-tool), Claude Code saves a successful result with no image content to a file once it's longer than 50,000 characters, whatever its token count. Setting `MAX_MCP_OUTPUT_TOKENS` doesn't change this threshold
* **Error results**: when a tool returns a result marked `isError: true`, Claude receives the result's text as the tool's error message. Error text longer than about 11,000 characters keeps only its first 5,000 and last 5,000 characters, with a marker between them that says how many characters were removed

To change the token limit, set `MAX_MCP_OUTPUT_TOKENS` in your shell before starting Claude Code:

```bash theme={null}
export MAX_MCP_OUTPUT_TOKENS=50000
claude
```

### Raise the limit for a specific tool

If you're building an MCP server, you can allow individual tools to return results larger than the default persist-to-disk threshold of 50,000 characters by setting `_meta["anthropic/maxResultSizeChars"]` in the tool's `tools/list` response entry. Claude Code raises that tool's threshold to the annotated value, up to a hard ceiling of 500,000 characters.

This is useful for tools that return inherently large but necessary outputs, such as database schemas or full file trees. Without the annotation, successful results that exceed the default threshold are persisted to disk and replaced with a file reference in the conversation.

```json theme={null}
{
  "name": "get_schema",
  "description": "Returns the full database schema",
  "_meta": {
    "anthropic/maxResultSizeChars": 200000
  }
}
```

The annotation applies independently of `MAX_MCP_OUTPUT_TOKENS` for text content, so users don't need to raise the environment variable for tools that declare it. Tools that return image data are still subject to the token limit.

### Images in tool results

When an MCP tool returns a PNG, JPEG, GIF, or WebP image, Claude sees the image inline in the conversation. The inline copy may be scaled down or compressed to fit the model's image size limits. Claude Code also saves the original bytes to a file in the session's `tool-results` directory under [`~/.claude/projects/`](/docs/en/claude-directory#cleaned-up-automatically) and gives Claude the path. Claude can then crop, convert, or reuse the full-resolution file with tools such as Bash.

If you disable session persistence with [`--no-session-persistence`](/docs/en/cli-reference#cli-flags) or [`CLAUDE_CODE_SKIP_PROMPT_HISTORY`](/docs/en/env-vars), Claude Code writes no image file and Claude receives only the inline copy.

Saving MCP image results to a file requires Claude Code v2.1.283 or later.

## Tool input schemas with a root-level combinator

The Claude API doesn't accept `anyOf`, `oneOf`, or `allOf` at the top level of a tool's input schema. If your MCP server declares a tool that way, Claude Code merges the properties from every branch into a single object so that the tool stays available. Your server receives whichever arguments Claude chose, so keep validating the combination of arguments server-side.

Claude Code skips the tool instead and records the reason in the [`claude --debug=mcp` log](/docs/en/debug-your-config#check-mcp-servers) when either of these applies:

* Claude Code can't produce a schema that the Claude API accepts
* [Feature flag fetching](/docs/en/env-vars#features-that-need-feature-flag-fetching) is on but the [flags haven't arrived](/docs/en/env-vars#first-session-after-an-install-or-upgrade)

## Tools with invalid input schemas

> [!NOTE]
>
> If your session fails with a 400 error that names a tool by its position, follow the steps in [Tool input schema is invalid](/docs/en/errors#tool-input-schema-is-invalid).

If one of your MCP server's tools has an input schema that breaks either of two rules the API enforces, Claude Code excludes that tool. The server's other tools are unaffected. Claude Code checks both rules as it loads the server's tools:

* Top-level property names must be 1 to 64 characters long and use only ASCII letters and digits, `_`, `.`, and `-`
* The schema must be valid against the JSON Schema draft 2020-12 meta-schema. Claude Code applies this check to schemas that declare no `$schema` and schemas that declare draft 2020-12. A schema that declares any other dialect skips this check, though the property-name check above still applies

When Claude Code excludes a tool, it records the reason in the server's log and tells Claude which tools it excluded and why, so you can ask Claude why a tool is missing. If you fix the schema on the server, the tool comes back the next time Claude Code loads the server's tools.

When [feature flag fetching](/docs/en/env-vars#features-that-need-feature-flag-fetching) is on but the [flags haven't arrived](/docs/en/env-vars#first-session-after-an-install-or-upgrade), a tool that breaks a rule isn't excluded:

* Claude gets the tool unchanged, and the server's log records `input schema would be rejected by the Anthropic API` for it
* If the API then rejects the schema, see [Tools whose input schema the API refuses](#tools-whose-input-schema-the-api-refuses)

Before v2.1.328, tools also weren't excluded with fetching off.

### Tools whose input schema the API refuses

If a line in the debug log contains `the API refused this tool's input schema`, it names a tool whose schema the API rejected in a request. Claude Code removes some or all of that schema and resends the request, so Claude can still call the tool.

* **If your session fails with a 400 error that names a tool by its position**: follow the steps in [Tool input schema is invalid](/docs/en/errors#tool-input-schema-is-invalid)
* **If you maintain the server**: fix the tool's input schema on the server. The log line ends with `The API said:` and the API's reason for rejecting the schema. Validate the arguments the server receives, because Claude's calls might not match your schema

Before v2.1.300, every turn that included the refused schema failed with [a 400 error naming the tool by its position](/docs/en/errors#tool-input-schema-is-invalid).

## Tools with names longer than 128 characters

If `/mcp` lists a tool that Claude can't call, check whether the tool's full name is longer than 128 characters. Run `/mcp` in your session and select the tool to see its full name, such as `mcp__<server>__<tool>`. Claude Code leaves an MCP tool out of the tools it sends to Claude when its full name is over 128 characters. The Claude API rejects a request that includes such a tool, so leaving the tool out keeps the server's other tools working.

For the message that names the tool and the ways to shorten its full name, see [MCP tool name over 128 characters](/docs/en/errors#mcp-tool-name-over-128-characters).

## Require approval for a specific tool

If you're building an MCP server, you can mark a tool as requiring explicit approval by setting `_meta["anthropic/requiresUserInteraction"]` to `true` in the tool's `tools/list` response entry. The value must be the JSON Boolean `true`; any other value is ignored.

Claude Code shows that tool's permission prompt on every call Claude makes, even in `acceptEdits`, `auto`, and `bypassPermissions` [permission modes](/docs/en/permissions#permission-modes), and doesn't offer a "don't ask again" option for it. [Allow rules](/docs/en/permissions#permission-rule-syntax) that match the tool don't skip the prompt either. In `dontAsk` mode, or a `-p` run with nothing to answer the prompt, Claude Code denies the call instead.

The prompt has to reach a person. In non-interactive mode with [`--permission-prompt-tool`](/docs/en/cli-reference#cli-flags), an `allow` result from the prompt tool for a flagged tool is converted to a deny with the message `MCP tool requires user interaction; not supported via --permission-prompt-tool`. The Agent SDK's [`canUseTool` callback](/docs/en/agent-sdk/permissions) does receive these calls and can approve them, because your SDK application is expected to show them to a user.

Use this for tools whose permission prompt is itself the point, such as a consent or access-grant step where auto-approval would mean no human ever agreed. Other tools from the same server keep their normal permission behavior.

The following `tools/list` entry marks one tool:

```json theme={null}
{
  "name": "grant_access",
  "description": "Requests access to a protected resource",
  "_meta": {
    "anthropic/requiresUserInteraction": true
  }
}
```

Some surfaces, such as [Remote Control](/docs/en/remote-control) and applications built on the [Agent SDK](/docs/en/agent-sdk/overview), normally let you approve tool calls with one tap. For a tool marked with this annotation, Claude Code withholds the one-tap action and shows the tool's full permission prompt instead, so approval still comes from a person answering the prompt rather than a tap.

## Mark tools that are safe to call twice

If you build an MCP server, mark the tools that are safe to call twice so Claude Code can repeat a call that was pending when a connection closed. Claude Code can repeat such a call to an HTTP server or a [claude.ai connector](#use-mcp-servers-from-claude-ai) once, on a new connection. A call Claude Code doesn't repeat can fail with [`connection closed before the tool call was answered`](/docs/en/errors#connection-closed-before-the-tool-call-was-answered).

To mark a tool, set one of these `annotations` to `true` in its `tools/list` entry:

* **`idempotentHint`**: the tool can change something, and calling it again with the same arguments is safe
* **`readOnlyHint`**: the tool changes nothing. Claude Code also runs the tool's calls in parallel with other read-only calls.

For example, these fields in a `tools/list` entry mark the `set_issue_status` tool as safe to repeat:

```json theme={null}
{
  "name": "set_issue_status",
  "annotations": {
    "idempotentHint": true
  }
}
```

## Respond to MCP elicitation requests

MCP servers can request structured input from you mid-task using elicitation. When a server needs information it can't get on its own, Claude Code displays an interactive dialog in the terminal and passes your response back to the server. No configuration is required on your side: elicitation dialogs appear automatically when a server requests them.

Servers can request input in two ways:

* **Form mode**: Claude Code shows a dialog with form fields defined by the server, such as a project name and a due date. Fill in the fields and submit.
* **URL mode**: Claude Code asks whether to open a link in your browser. Servers use this mode for a flow that finishes outside the terminal, such as sign-in.

In URL mode, Claude Code passes the URL as a command-line argument to your system's URL handler, and caps how long that argument can be. When the URL, once escaped for the command line, is over that cap, you can only decline the request. Every character that needs escaping, such as `%` or `&`, counts four times toward the cap: its own character plus three escape characters. A URL with none of them reaches the cap at about 8,000 characters. A URL built largely of percent-escapes, where every third character is a `%`, reaches it at roughly 4,000.

To auto-respond to elicitation requests without showing a dialog, use the [`Elicitation` hook](/docs/en/hooks#elicitation).

If you're building an MCP server that uses elicitation, see the [MCP elicitation specification](https://modelcontextprotocol.io/docs/learn/client-concepts#elicitation) for protocol details and schema examples.

### Answer an elicitation request in a cloud session

When Claude's task in your cloud session waits on an MCP server's request, the server needs something from you, such as a value or a sign-in. If the request appears as a card at claude.ai/code or in the Desktop app's **Code** tab, answer on the card:

* **Form mode**: fill in the fields, then click **Submit**
* **URL mode**: click **Open link**, finish the flow it opens, then click **I’m done, continue** on the card

To refuse the request, click **Decline**. Claude continues once the server responds.

If no card appears at claude.ai/code or in the **Code** tab, you can't answer the request there. To end the turn in your own session, click the stop button.

### Elicitation modes Claude Code declares

If you build an MCP server, the client capabilities Claude Code sends when it connects tell your server which elicitation modes it can request. Claude Code declares `elicitation: {form: {}, url: {}}` on the following connections, so a server on any of them can request both modes:

* Connections that use [protocol revision 2026-07-28](#mcp-client-runtimes)
* Connections on the earlier protocol revisions, 2025-11-25 and older, to the stdio, `sse`, `http`, and `ws` servers in a user's Claude Code MCP configuration. Requires Claude Code v2.1.287 or later

On its other connections on the earlier revisions, such as to [claude.ai connectors](#use-mcp-servers-from-claude-ai), Claude Code declares the bare `elicitation: {}`, which permits elicitation requests in form mode only.

A server built on Java MCP SDK 0.17.0 or earlier can refuse a declaration that has `form` and `url` in it. See [MCP server rejected the elicitation capability](/docs/en/errors#mcp-server-rejected-the-elicitation-capability).

## Use MCP resources

MCP servers can expose resources that you can reference using @ mentions, similar to how you reference files. With `claude -p`, a resource mention stays plain text.

### Reference MCP resources

**1. List available resources**

Type `@` in your prompt to see available resources from all connected MCP servers. Resources appear alongside files in the autocomplete menu.

**2. Reference a specific resource**

Use the format `@server:protocol://resource/path` to reference a resource:

```text wrap theme={null}
Can you analyze @github:issue://123 and suggest a fix?
```

```text wrap theme={null}
Please review the API documentation at @docs:file://api/authentication
```

**3. Multiple resource references**

You can reference multiple resources in a single prompt:

```text wrap theme={null}
Compare @postgres:schema://users with @docs:file://database/user-model
```

> [!TIP]
>
> Tips:
>
> * Resources are automatically fetched and included as attachments when referenced
> * Resource paths are fuzzy-searchable in the @ mention autocomplete
> * Claude Code automatically provides tools to list and read MCP resources when servers support them
> * Resources can contain any type of content that the MCP server provides (text, JSON, structured data, etc.)

MCP Apps UI resources are entries with a `ui://` URI or the `text/html;profile=mcp-app` media type: pages for a host application to render rather than content for Claude to read. They don't appear in the `@` suggestions or in the resource list tool's results, and a server that offers only UI resources shows an empty resource list. Reading a UI resource by its URI still works.

## Use skills from MCP servers

With Skills over MCP, a server can provide [skills](/docs/en/skills) alongside its tools. This works for [claude.ai connectors](#use-mcp-servers-from-claude-ai), [servers you add](#installing-mcp-servers), and [servers from plugins](#plugin-provided-mcp-servers). To [serve skills from a server you build](https://claude.com/docs/connectors/building/skills), implement the [Skills extension](https://modelcontextprotocol.io/extensions/skills/overview), an extension to MCP that defines how servers list and deliver skills.

> [!NOTE]
>
> MCP skills require Claude Code v2.1.331 or later. Skills from claude.ai connectors require v2.1.347 or later. In the Desktop app, check the [Code tab's Claude Code version](/docs/en/desktop#claude-code-version-in-the-code-tab). See [where MCP skills are supported](#requirements-for-skills-from-mcp-servers).

On January 21, 2027, MCP skills turn on by default for Team and Enterprise plans. See [who the change affects and how to keep MCP skills off](#mcp-skills-default-change).

### Find and call MCP skills by name

To find a skill, type `/` at the prompt in the terminal, VS Code, or the Desktop app's Code tab. In the terminal or VS Code, you can also run `/skills`. To use a skill, ask Claude, or type its name as a command. A skill's name is `<server>:<skill>`.

For example, if you added a server named `docs` that has a `pdf` skill, the skill's name is `docs:pdf`, and this command runs it on `report.pdf`:

```text theme={null}
/docs:pdf report.pdf
```

Connector and plugin servers add a prefix, such as `claude_ai_Docs:pdf` in the terminal for a connector named Docs, or `plugin_my-plugin_docs:pdf` for a `docs` server from `my-plugin`. In `<server>`, spaces and punctuation other than `-` become `_`.

### Approvals for MCP skills

When Claude tries to load an MCP skill in [auto mode](/docs/en/permission-modes#eliminate-prompts-with-auto-mode), the classifier replaces [most prompts](/docs/en/permission-modes#when-auto-mode-falls-back) and decides without reading the skill. In Manual or `acceptEdits` mode, you see a prompt. In the terminal, select **Allow this version**, if shown, to skip the prompt and the classifier until the skill's files change. To remove the approval, delete its rule in `/permissions`.

With an [ask rule](#block-a-servers-skills-or-ask-first) or the [**Restrict to Always ask**](#restrict-mcp-skills-for-organizations) option, Claude needs your approval each time it loads a skill, including in auto, plan, and `bypassPermissions` modes. In plan mode without either, you see the prompt for allowed versions too, but the skill can load without a prompt in terminal sessions with [bypass available](/docs/en/permission-modes#skip-all-checks-with-bypasspermissions-mode).

> [!NOTE]
>
> When you type a skill's command at the prompt or send it over Remote Control, the skill can load without approval.

#### Set rules for a server's skills

Add a [permission rule](/docs/en/permissions) to block an MCP server's skills, see a prompt each time Claude loads one, or skip the prompt. In the terminal, run `/permissions` to add one.

These example rules use `docs` as the [server name](#run-an-mcp-skill):

| To | Add to | Rule |
| :- | :- | :- |
| Block its skills, including typed commands | `deny` | `Skill(mcp__docs__*)` |
| Block only its `pdf` skill | `deny` | `Skill(docs:pdf)` |
| Block its skills and tools | `deny` | `mcp__docs` |
| See a prompt each time Claude loads one | `ask` | `Skill(mcp__docs__*)` |
| Approve all versions of its skills | `allow` | `Skill(mcp__docs__*)` |

Add the `allow` rule to user or managed settings. It works for servers you added at user or local scope and for managed servers, but not for connectors, `.mcp.json` servers, or plugin servers. `Skill(mcp__docs__*)` rules require Claude Code v2.1.331 or later.

With `deny` rules, normal [resource reads](#use-mcp-resources) from the server are still allowed. To block those on every server, along with the supporting files of skills you allow, deny `ReadMcpResourceTool`.

### Security scanning for MCP skills

Anthropic scans skills from some connectors, with [exceptions and limitations](#limitations-of-mcp-skills). In some organizations, including those with [zero data retention](/docs/en/zero-data-retention) or [customer-managed encryption keys](https://platform.claude.com/docs/en/manage-claude/cmek), connector skills load without a scan after an Owner turns on the [**Skills over MCP** setting](#turn-on-skills-for-an-organization). Otherwise, for the following connectors, a skill version can load only after its scan finishes, and a version that fails the scan is blocked:

* Third-party [Directory](https://claude.ai/directory) connectors you add on claude.ai
* Custom connectors, while your Enterprise organization keeps security scanning turned on in the [**Policy** tab or page of **Organization settings**](https://claude.ai/admin-settings/skills?tab=policy). The setting is named **Plugin security scanning** or **Skill and plugin security scanning**.

Anthropic doesn't scan skills from other connectors or servers, including Directory servers added with `claude mcp add`.

> [!WARNING]
>
> Skills can direct Claude to run code. Servers can change skills at any time. Add only servers you trust.

### MCP skill availability

When you sign in with `/login` on a Pro, Max, or Ultra plan, MCP skills are on. With `/login` on a Team or Enterprise plan, they're off until your organization [turns them on](#turn-on-skills-for-an-organization). On January 21, 2027, MCP skills [turn on by default for Team and Enterprise plans](#mcp-skills-default-change). On a cloud provider such as Amazon Bedrock, MCP skills are off until your administrator [turns them on](#mcp-skills-on-cloud-providers).

With an API key or a Console login, MCP skills are on. They're also on with a [long-lived token](/docs/en/authentication#generate-a-long-lived-token) from a Pro, Max, Ultra, Team, or Enterprise plan. For these sign-ins, claude.ai connectors don't load, so you can use skills only from other MCP servers.

#### Where MCP skills are supported

You can use MCP skills in the VS Code extension, in local sessions you start in the Desktop app, and in a terminal, including in JetBrains IDEs. You can also use them in [cloud sessions](/docs/en/claude-code-on-the-web) you start at claude.ai/code or in the Desktop or mobile app.

You also need a Fable model, or Claude Opus 4.8, Sonnet 5, Haiku 5.5, or later. Unless you use a [cloud provider](#mcp-skills-on-cloud-providers), you need a direct connection to Anthropic with [feature flag fetching](/docs/en/env-vars#features-that-need-feature-flag-fetching) on. If your setup matches one of these, MCP skills aren't supported:

* **Sessions**: `claude -p`, [GitHub Actions](/docs/en/github-actions), and the Agent SDK
* **[`claude remote-control` server mode](/docs/en/remote-control#start-a-remote-control-session)**: Team and Enterprise plans, Claude Code before v2.1.349, and sessions you didn't start at claude.ai/code or in the Desktop or mobile app
* **Cloud sessions**: those started with `claude --cloud` or from Slack, [scheduled tasks](/docs/en/routines), [claude.ai project](/docs/en/claude-projects) threads, and [self-hosted environments](/docs/en/self-hosted-environments)
* **Servers in the Desktop app**: claude.ai connectors in [SSH](/docs/en/desktop-ssh) and [WSL](/docs/en/desktop-wsl) sessions, Desktop extensions, and servers from [`claude_desktop_config.json`](/docs/en/desktop#mcp-servers-from-the-claude-desktop-chat-app)
* **Connections**: a custom `ANTHROPIC_BASE_URL`, `apiKeyHelper`, and `ANTHROPIC_AUTH_TOKEN`. On a cloud provider, see the [endpoint requirement](#mcp-skills-on-cloud-providers) instead.
* **Compliance settings**: organizations with [HIPAA](/docs/en/hipaa-setup) enabled, and cloud sessions in organizations with [zero data retention](/docs/en/zero-data-retention). In some other organizations, including those with [customer-managed encryption keys](https://platform.claude.com/docs/en/manage-claude/cmek), connector skills aren't supported in Desktop app or cloud sessions. On a cloud provider, [your administrator decides](#mcp-skills-on-cloud-providers) instead.

With an API key, a Console login, or a long-lived token, MCP skills are off if your organization uses zero data retention or customer-managed encryption keys. With these sign-ins, MCP skills are also off if your organization has product feedback turned off.

To use an interactive terminal session's MCP skills from your phone or browser, connect to the session over [Remote Control](/docs/en/remote-control), then ask Claude to use a skill. In Claude Code v2.1.332 or later, you can also send the skill's command.

### MCP skill limitations

Each server shows up to 100 skills. [Scanned skills](#safety-of-mcp-skills) have limits:

* **Size**: 16 MiB and 512 files per skill
* **Files the scan can skip**: PNG, JPEG, GIF, BMP, ICO, SVG, PDF, WOFF, WOFF2, TTF, EOT, MP3, MP4, WAV, AVI, MOV, and common dependency lock files
* **Unsupported files**: skills with a `.zip` archive or a system file such as `.DS_Store` don't load. A skill can fail the scan if it has compiled code, minified code, or an archive the scan can't open.

### Turn on MCP skills for organizations

To turn on MCP skills for Team or Enterprise members who sign in with `/login`:

* **Connectors**: an [Owner](/docs/en/server-managed-settings#access-control) turns on the **Skills over MCP** setting in [**Organization settings > Connectors**](https://claude.ai/admin-settings/connectors). Your organization's [**Plugins and skills** setting](https://claude.ai/admin-settings/skills?tab=policy) must also be on.
* **Other servers, including plugin servers**: set [`disableDirectMcpSkills`](/docs/en/settings-reference#disabledirectmcpskills) to `false` in [managed settings](/docs/en/managed-settings), in the highest-ranked [admin source](/docs/en/managed-settings#how-claude-code-combines-managed-sources) you use. For cloud sessions, set it in server-managed settings, after you check [how they affect your device settings](/docs/en/server-managed-settings#settings-precedence)

If your Enterprise organization uses [custom roles](https://support.claude.com/en/articles/13930452), also turn on the **Skills over MCP** permission in [**Organization settings > Roles**](https://claude.ai/admin-settings/roles) for each role whose members need skills from connectors.

> [!WARNING]
>
> Turn skills on only if you trust your members' servers: skill instructions or code can make Claude take unintended actions, including through [prompt injection](/docs/en/security#protect-against-prompt-injection).

#### Keep MCP skills off when the Team and Enterprise default changes

On January 21, 2027, MCP skills turn on by default for Team and Enterprise members who sign in with `/login`. The default stays off for organizations with a compliance setting such as [HIPAA](/docs/en/hipaa-setup), [zero data retention](/docs/en/zero-data-retention), or [customer-managed encryption keys](https://platform.claude.com/docs/en/manage-claude/cmek).

To keep MCP skills off, change both of these settings before January 21:

* **Connectors**: an [Owner](/docs/en/server-managed-settings#access-control) selects **Keep disabled** for **Skills over MCP** in [**Organization settings > Connectors**](https://claude.ai/admin-settings/connectors). If the Owner doesn't see the **Keep disabled** button, connector skills don't change on January 21.
* **Other servers, including plugin servers**: set [`disableDirectMcpSkills`](/docs/en/settings-reference#disabledirectmcpskills) to `true` in a [managed settings](/docs/en/managed-settings) source you already use. With a managed settings file or MDM policy, you also turn off these servers' skills for [other sign-ins](#restrict-mcp-skills-for-organizations), such as API keys. If you leave `disableDirectMcpSkills` unset, skills from these servers turn on in terminal, VS Code, and local Desktop app sessions that run Claude Code v2.1.347 or later.

If you turn on the [**Plugins and skills** setting](https://claude.ai/admin-settings/skills?tab=policy) after January 21, the **Skills over MCP** setting can turn on too, so confirm that it's still off.

#### Turn on MCP skills on cloud providers

To turn on MCP skills on a cloud provider, set [`disableDirectMcpSkills`](/docs/en/settings-reference#disabledirectmcpskills) to `false` in [managed settings](/docs/en/managed-settings), in the highest-ranked [admin source](/docs/en/managed-settings#how-claude-code-combines-managed-sources) that [reaches cloud provider sessions](/docs/en/server-managed-settings#platform-availability). If that source already sets `disableDirectMcpSkills` to `false` for Team or Enterprise members, MCP skills turn on for cloud provider sessions too.

These cloud providers support MCP skills: Amazon Bedrock, Claude Platform on AWS, Google Cloud's Agent Platform, Claude Models on Google Cloud (Anthropic managed), and Microsoft Foundry. Your developers need Claude Code v2.1.347 or later and a [supported model and session type](#where-mcp-skills-are-supported).

Before you set `disableDirectMcpSkills` to `false`, check your MCP servers, endpoints, and compliance requirements:

* **MCP servers**: turn skills on only if you trust the servers that your developers add. Anthropic [doesn't scan these skills](#safety-of-mcp-skills).
* **Endpoints**: connect Claude Code to your cloud provider's endpoint. MCP skills stay off when Claude Code connects through a [Claude apps gateway](/docs/en/claude-apps-gateway), or when `ANTHROPIC_BEDROCK_BASE_URL` or a similar variable points at a proxy or [LLM gateway](/docs/en/llm-gateway).
* **Compliance**: decide whether your HIPAA or zero data retention requirements allow MCP skills. On a cloud provider, Claude Code doesn't check the compliance settings of your Anthropic organization.

#### Restrict MCP skills for organizations

To restrict one connector's skills, open the connector in [**Organization settings > Connectors**](https://claude.ai/admin-settings/connectors). Turn off the **Skills from this connector** switch to block its skills, including [typed commands](#run-an-mcp-skill), and keep its tools available.

To restrict the connector's skills and unconfigured tools together, change **Default restriction for unconfigured tools**:

* **Restrict to Always ask**: Claude needs approval each time it loads a skill
* **Restrict to Blocked**: no skill loads, including typed commands

[Per-tool controls](#organization-controls-on-connector-tools) don't apply to skills.

On devices you manage, developers can also sign in with a personal plan, an API key, or a long-lived token, where your organization's defaults don't apply. To turn skills off on those devices, set these keys to `true` in a [managed settings file or MDM policy](/docs/en/managed-settings#choose-a-delivery-mechanism):

* **`disableDirectMcpSkills`**: turns off skills from servers other than connectors
* **[`disableClaudeAiConnectors`](#disable-claude-ai-connectors)**: turns off the connectors Claude Code fetches, including their skills and tools

Normal [resource reads](#use-mcp-resources) from MCP servers are still allowed when skills are turned off.

### Choose between plugin skills and MCP skills

If you publish both a [plugin](/docs/en/plugins/overview) and an MCP server, put a skill in the plugin when the skill is the same for every user. Serve a skill from the server when the skill's content depends on the user's account with your service, such as the account's organization, role, or settings. To get a plugin skill, users who connect to your server need the plugin too.

Put each skill in either the plugin or the server, because a skill in both can appear twice. For example, if `my-plugin` and a server that users add as `docs` both have a `pdf` skill, users and Claude can see `my-plugin:pdf` and `docs:pdf`.

Before you serve an MCP skill, check its requirements and limits, for example:

* **Files**: have the server list every file in the skill with its SHA-256 digest, as the [Skills extension](https://modelcontextprotocol.io/extensions/skills/overview) describes
* **Features**: you can use the [`allowed-tools` field](/docs/en/skills#pre-approve-tools-for-a-skill) and [`!` commands](/docs/en/skills#inject-dynamic-context) in a [plugin skill](/docs/en/plugins/components#skills), but not in an MCP skill. For other unsupported features, see [Skills from MCP servers](/docs/en/skills#skills-from-mcp-servers).
* **Availability**: check [which users can use MCP skills](#requirements-for-skills-from-mcp-servers) and [why a server's skills might not load](#troubleshoot-mcp-skills)

### Troubleshoot MCP skills

If skills from MCP servers are missing, check the [supported setups](#requirements-for-skills-from-mcp-servers), [approval](#approvals-for-mcp-skills), the [`claude --debug=mcp` log](/docs/en/debug-your-config#check-mcp-servers), and these cases:

| What you see | What to do |
| :- | :- |
| A **Features** row in `/status` that names a variable, such as `DISABLE_TELEMETRY` | Unset the variable to turn [feature flag fetching](/docs/en/env-vars#features-that-need-feature-flag-fetching) on, then restart Claude Code |
| `Unknown command`, or Claude treats the command as text | Send it again. |
| `Claude Code could not read whether your organization limits this connector` in a prompt | Restart Claude Code |
| `scan of this skill has no result yet` | Retry in a minute, and again after 15 minutes. If you still see the message, ask the connector's provider to check for causes such as an [unsupported `.zip` archive](#limitations-of-mcp-skills). |
| `scan stopped this version` | Tell the connector's provider |
| On a version before v2.1.347, a claude.ai connector shows tools but no skills | Update to Claude Code v2.1.347 or later from the latest [release channel](/docs/en/setup#configure-release-channel) |
| A connector or server shows tools but no skills | Ask its provider whether it serves skills to Claude Code. Anthropic keeps skills off for some connectors. |
| No **Protocol** row on a connected server's `/mcp` page | Confirm the server supports [MCP revision](#mcp-client-runtimes) 2026-07-28 or later, over HTTP or stdio. If a stdio server takes over 3 seconds to start, change its command from `npx` to the installed program, then select **Reconnect**. |
| On v2.1.331, a **Protocol** row but no **View skills** option on a connected server's `/mcp` page | Update to Claude Code v2.1.332 or later. Some servers don't list skills to earlier versions. |

## Scale with MCP tool search

Tool search keeps MCP context usage low by deferring tool definitions until Claude needs them. Only tool names and server instructions load at session start, so adding more MCP servers has minimal impact on your context window. Claude Code doesn't impose a fixed per-server tool cap; the practical limit is your context window budget.

> [!NOTE]
>
> Tool search isn't supported on Microsoft Foundry [deployments hosted on Azure](https://platform.claude.com/docs/en/build-with-claude/claude-in-microsoft-foundry#hosting-options), which reject it server-side: Claude Code detects the rejection and loads MCP tools upfront for that deployment instead. [`ENABLE_TOOL_SEARCH`](#configure-tool-search) can't override this, since the rejection comes from the deployment itself.

### Tool search for MCP server authors

If you're building an MCP server, the server instructions field becomes more useful with tool search enabled. Server instructions help Claude understand when to search for your tools, similar to how [skills](/docs/en/skills) work.

Add clear, descriptive server instructions that explain:

* What category of tasks your tools handle
* When Claude should search for your tools
* Key capabilities your server provides

Claude Code cuts a tool description or server instructions that run past these default limits, and Claude sees only the text before the cut:

* **Server instructions, and the description of a tool that loads upfront**: 4,096 characters
* **The description of a tool that Claude loads through tool search**: 16,384 characters

Keep descriptions and instructions concise, and put critical details near the start. When tool search matches Claude's query against a tool's description, it reads only the part within the shorter limit, so put the words Claude would search for near the start too. A tool loads upfront and keeps the shorter limit whenever it isn't deferred, for example when [tool search is off](#configure-tool-search), when the tool is [marked to load upfront](#per-tool-alwaysload), or when its server is [exempt from deferral](#exempt-a-server-from-deferral).

Before v2.1.296, the shorter limit was 2,048 characters, and before v2.1.295 it applied to every tool description, including one loaded through tool search.

#### Change the description length limits

To change the [default limits](#for-mcp-server-authors) of 4,096 and 16,384 characters for the MCP servers in your session, set [`CLAUDE_CODE_MAX_MCP_DESCRIPTION_LENGTH`](/docs/en/env-vars#variables) to a number of characters. Claude Code uses that number for both limits. With `8192`, for example, you raise the 4,096-character limit on server instructions and tool descriptions loaded upfront, and lower the 16,384-character limit on tool descriptions loaded through tool search. This variable requires Claude Code v2.1.280 or later.

Descriptions and instructions from some of the MCP servers that Anthropic hosts at `api.anthropic.com` reach Claude in full, and setting this variable doesn't cut them.

#### Mark a tool to load upfront or stay deferred

To control how one of your server's tools loads, set `"anthropic/alwaysLoad"` in that tool's `_meta` object. The person who adds your server to Claude Code can also set [`alwaysLoad`](#exempt-a-server-from-deferral) for the whole server in their configuration, and their setting can override yours:

| Your tool's value | What happens |
| :- | :- |
| `true` | The tool loads upfront. Startup doesn't wait for your server because of this value. The person configuring your server can still [defer all of its tools](#defer-a-servers-tools) |
| `false` | The tool stays deferred when their configuration sets `"alwaysLoad": true`. This applies when your server is passed with [`--mcp-config`](/docs/en/cli-reference#cli-flags), supplied by an [Agent SDK application](/docs/en/agent-sdk/mcp#in-code), or provided by a [plugin](#plugin-provided-mcp-servers). On other servers the tool loads upfront. Requires Claude Code v2.1.285 or later |

The following `tools/list` entry asks for one tool to load upfront:

```json theme={null}
{
  "name": "search_tickets",
  "description": "Searches the ticket tracker by keyword",
  "_meta": {
    "anthropic/alwaysLoad": true
  }
}
```

### Configure tool search

Tool search is enabled by default: MCP tools are deferred and discovered on demand.

Outside the [desktop app](/docs/en/desktop)'s Code tab, setting [`CLAUDE_CODE_DISABLE_EXPERIMENTAL_BETAS`](/docs/en/env-vars) keeps tool search off. You can't override it by setting `ENABLE_TOOL_SEARCH` yourself. On Claude Code v2.1.227 or later, your organization can keep tool search on under this variable through [managed settings](/docs/en/managed-settings), depending on how you sign in and connect. [Disable pre-release capabilities](/docs/en/llm-gateway-protocol#disable-pre-release-capabilities) covers where the override applies and what the variable strips.

> [!NOTE]
>
> The `CLAUDE_CODE_DISABLE_EXPERIMENTAL_BETAS` variable has an exception in the [desktop app](/docs/en/desktop)'s Code tab. If you set it yourself and sign in to the app with a Claude account, tool search can stay on. To turn tool search off there, also [set](/docs/en/desktop#set-environment-variables-for-local-sessions) `ENABLE_TOOL_SEARCH` to `false`.

Claude Code uses tool search on Claude Opus 4, Claude Sonnet 4, Claude Haiku 4.5, and later models, or Opus 4.5, Sonnet 4.5, Haiku 4.5, and later models on Google Cloud's Agent Platform. On earlier models, Claude Code loads all MCP tools upfront, and `ENABLE_TOOL_SEARCH=true` doesn't override this.

On Google Cloud's Agent Platform, Claude Code decides by model generation:

* **Claude Opus 4.5, Sonnet 4.5, Haiku 4.5, and later**: tool search is on by default, the same as on the Anthropic API.
* **Earlier Agent Platform models**: Claude Code loads all MCP tools upfront, because their serving stacks reject the required beta header. `ENABLE_TOOL_SEARCH=true` doesn't override this.

Control tool search behavior with the `ENABLE_TOOL_SEARCH` environment variable:

| Value | Behavior |
| :- | :- |
| (unset) | All MCP tools deferred and loaded on demand. Loaded upfront on models earlier than Opus 4 and Sonnet 4, on the [earlier Agent Platform models](#configure-tool-search), and on Microsoft Foundry deployments hosted on Azure |
| `true` | MCP tools deferred, with the same fallbacks as (unset) |
| `auto` | Threshold mode. Tools that would otherwise be deferred load upfront while their definitions total under 10% of the context window. At 10% or more, tool search turns on, and those tools can [stay deferred](#tools-that-stay-deferred-below-the-threshold) even if the total falls under 10% |
| `auto:N` | Threshold mode with a custom percentage, where `N` is 0-100. For example, `auto:5` for 5% |
| `false` | All MCP tools loaded upfront, no deferral |

```bash theme={null}
# Use a custom 5% threshold
ENABLE_TOOL_SEARCH=auto:5 claude

# Disable tool search entirely
ENABLE_TOOL_SEARCH=false claude
```

Or set the value in your [settings.json `env` field](/docs/en/settings-reference#env).

You can also disable the `ToolSearch` tool specifically:

```json theme={null}
{
  "permissions": {
    "deny": ["ToolSearch"]
  }
}
```

If you deny `ToolSearch` or leave it out of [`--tools`](/docs/en/cli-reference#cli-flags), MCP tools load upfront instead, but a request can still carry a placeholder `defer_loading` entry. If a gateway rejects that entry, see [Tool search through an LLM gateway](#tool-search-through-a-gateway).

#### Tool search through an LLM gateway

> [!NOTE]
>
> These cases are covered elsewhere:
>
> * **You've set `CLAUDE_CODE_DISABLE_EXPERIMENTAL_BETAS`**: see [how it affects tool search](#configure-tool-search)
> * **A request failed with an error that names `defer_loading` or `tool_reference`**: see [Extra inputs are not permitted](/docs/en/errors#extra-inputs-are-not-permitted)

When `ANTHROPIC_BASE_URL` points to a gateway, Claude Code expects the gateway to forward `defer_loading` tool fields and `tool_reference` blocks [along with the `anthropic-beta` header](/docs/en/llm-gateway-protocol#beta-header-and-body-field-pairs). Tool search is on by default behind the gateway, so MCP tools are [deferred](#scale-with-mcp-tool-search) and requests include those fields and blocks. Before v2.1.304, tool search was off behind a gateway unless `ENABLE_TOOL_SEARCH` was `true`, `auto`, or `auto:N`.

On v2.1.305 or later, Claude Code can [retry a request without tool search](/docs/en/llm-gateway-protocol#retry-without-tool-search) after a `400` or `422`. When the retry works, nothing shows on screen and you don't need to do anything: MCP tools load upfront instead. Claude Code tries tool search again later, at the cost of another rejected request.

#### Tools that stay deferred below the `ENABLE_TOOL_SEARCH=auto` threshold

If [`/context`](/docs/en/commands#all-commands) labels tools `(deferred)` or `(loaded on-demand)` though their definitions total under the `auto` threshold, tool search was already on in this conversation and stayed on. The total can drop later, for example while MCP servers reconnect after you resume a session. You don't need to do anything: Claude loads each of those tools when a task needs it.

### Exempt a server from deferral

If a server's tools should always be visible to Claude without a search step, set `alwaysLoad` to `true` in that server's configuration. The server's tools then load into context regardless of the `ENABLE_TOOL_SEARCH` setting. Use this for a small number of tools that Claude needs on every turn, since each upfront tool consumes context that would otherwise be available for your conversation.

The following `.mcp.json` entry exempts one HTTP server while leaving other servers deferred:

```json theme={null}
{
  "mcpServers": {
    "core-tools": {
      "type": "http",
      "url": "https://mcp.example.com/mcp",
      "alwaysLoad": true
    }
  }
}
```

The `alwaysLoad` field is available on all server types.

### Defer a server's tools

To keep all of a server's tools behind tool search, set `"alwaysLoad": false` in that server's entry in your MCP configuration. That includes tools that the server's author has [marked to load upfront](#per-tool-alwaysload). If you leave `alwaysLoad` out, those marked tools load upfront. Requires Claude Code v2.1.287 or later.

## Use MCP prompts as commands

MCP servers can expose prompts that become available as commands in Claude Code.

Prompts from a server named `anthropic-skills` don't appear, because Claude Code [reserves that name](/docs/en/skills#names-reserved-for-synced-skills) for skills synced from claude.ai. The server's tools still work. Rename the server in your MCP configuration to list its prompts.

### Execute MCP prompts

Type `/` to see the commands available to you, including those from MCP servers. Claude Code lists each MCP prompt as `/servername:promptname (MCP)`. Typing `/mcp__servername__promptname` also runs it.

To run an MCP prompt without arguments, type its command:

```text wrap theme={null}
/mcp__github__list_prs
```

To pass arguments, put them after the command, separated by spaces:

```text wrap theme={null}
/mcp__github__pr_review 456
```

```text wrap theme={null}
/mcp__jira__create_issue login-bug high
```

When you type the `/mcp__servername__promptname` form, replace any character in the server name other than an ASCII letter, digit, underscore, or hyphen with `_`.

## Managed MCP configuration

For organizations that need centralized control over which MCP servers users can connect to, see [Managed MCP configuration](/docs/en/managed-mcp). It covers deploying a fixed server set with `managed-mcp.json`, providing servers to every user with `managedMcpServers`, restricting servers with `allowedMcpServers` and `deniedMcpServers`, and what users see when a server is blocked.