# Connect to MCP servers
Source: https://code.claude.com/docs/en/mcp-quickstart

Add an MCP server to Claude Code, verify the connection, and find the configuration on disk.

The [Model Context Protocol (MCP)](https://modelcontextprotocol.io/introduction) lets Claude Code use tools beyond its built-in set, such as searching an issue tracker, querying a database, or controlling a web browser. These tools come from MCP servers, which run on your machine or as hosted services.

This guide walks you through connecting one MCP server end to end with the Claude Code CLI. By the end, you'll have a server connected and responding, know where its configuration lives on disk, and know how to fix the most common connection errors.

> [!NOTE]
>
> You can also add MCP servers from other surfaces, including the desktop app, VS Code, and the web. See [Connect from other surfaces](#connect-from-other-surfaces).

For every way to connect and configure MCP servers in Claude Code, see the [MCP reference](/docs/en/mcp).

## Before you begin

Make sure you have:

* [Claude Code installed](/docs/en/quickstart) and authenticated
* A terminal open in a project directory. Any directory works, including an empty one.

## Add and verify a server

The example below connects to the [Claude Code documentation MCP server](https://code.claude.com/docs/mcp), a hosted server with full-text search over the Claude Code docs. It doesn't require authentication or any special configuration, so it works well as a first server to test the setup flow with.

The steps are the same for any server: add it, check the connection status, then use it in a session, with an optional cleanup step at the end. Some servers add a step, like a browser sign-in, shown in [Additional MCP server examples](#additional-mcp-server-examples). For more servers to connect, browse the [Anthropic Directory](/docs/en/mcp#find-and-build-mcp-servers).

**1. Add the MCP server**

Register the server with Claude Code. Run this in your terminal, not inside a `claude` session: you're configuring the server before starting a conversation.

```bash theme={null}
claude mcp add --transport http claude-code-docs https://code.claude.com/docs/mcp
```

The parts of the command:

* `claude mcp add`: registers a server with Claude Code.
* `--transport http`: the server is hosted at a URL rather than run as a local process.
* `claude-code-docs`: a name you make up. Calling the same server `docs` would work identically. Claude Code uses whatever name you pick to label the server's tools in Claude's output and to refer to the server in commands like `claude mcp remove`.
* `https://code.claude.com/docs/mcp`: the URL where the server is hosted.

The command prints a confirmation like `Added HTTP MCP server claude-code-docs with URL: https://code.claude.com/docs/mcp to local config`, followed by a `File modified:` line showing the configuration file it wrote. The `local config` part means the server is registered to you, in this project: if you start Claude Code in a different project, this server isn't active there. To register a server once for all your projects, add it at user scope, covered in [Change server scope](#change-server-scope).

**2. Check the connection status**

Confirm the server appears in your server list and check its status:

```bash theme={null}
claude mcp list
```

The server appears with a status indicator:

| Status | Meaning |
| :- | :- |
| `✔ Connected` | Ready to use. This is what you should see for `claude-code-docs` |
| `! Connected · tools fetch failed` | The server connected but couldn't list its tools. Run `claude mcp get <name>` for the error detail |
| `! Needs authentication` | The server is reachable but needs a browser sign-in, or a token passed with `--header`. See [Connect a server that requires sign-in](#connect-a-server-that-requires-sign-in) |
| `✘ Failed to connect` | Server didn't respond. See [Troubleshooting](#troubleshooting) |
| `✘ Connection error` | The connection attempt threw an error. See [Troubleshooting](#troubleshooting) |
| ``⏸ Pending approval (run `claude` here and approve when asked)`` | A project-scoped server you haven't approved yet. See [Edit .mcp.json directly](#edit-mcp-json-directly) |
| `⊘ Disabled for this project (re-enable via /mcp)` | A server turned off for this project by the project's `disabledMcpServers` list. See [Disable a server without removing it](/docs/en/mcp#disable-a-server-without-removing-it) |
| `✘ Blocked by enterprise managed policy` | One of your organization's policies blocks this server, so Claude Code won't connect. Ask your administrator which policy. See [Server status](/docs/en/mcp#server-status) |

Some legacy Windows consoles, such as the default console on Windows 10, don't support these Unicode glyphs and show `√` and `×` in place of `✔` and `✘`.

**3. Use the server**

Start a session and ask Claude to use the new server by name:

```bash theme={null}
claude
```

```text wrap theme={null}
Use the claude-code-docs server to look up what MCP_TIMEOUT does
```

> [!NOTE]
>
> You don't normally need to name a server in your prompt, since Claude chooses relevant tools on its own. Naming it here guarantees the demonstration goes through the new server rather than another tool, such as web fetch, that could answer the same question.

If Claude Code asks for permission the first time Claude calls the server, approve it. The tool call in Claude's output is labeled with the server name, which is how you confirm the answer came from the MCP server rather than Claude's built-in knowledge.

**4. Remove the server**

This step is optional. When you're done experimenting, you can remove the server:

```bash theme={null}
claude mcp remove claude-code-docs
```

The command confirms with `Removed MCP server "claude-code-docs" from local config` and a `File modified:` line showing the file it updated.

> [!NOTE]
>
> Each connected server takes some space in [Claude's context window](/docs/en/how-claude-code-works#the-context-window) because its tool names and server instructions load into every session. Removing servers you no longer use keeps that space free.

## Where servers are saved

The `claude mcp add` command writes the server's details to a configuration file. By default it registers the server at `local` scope: private to you, active only in the current project. Pass `--scope user` to register it once for all your projects, or `--scope project` to share it with teammates. [Change server scope](#change-server-scope) walks through both.

> [!NOTE]
>
> `claude mcp add` works the same in every shell, including PowerShell and Command Prompt. Inside a `claude` session, use the `/mcp` command to check and manage servers you've already added.

There are other ways to add a server, each with its own section:

* [Add a local server](#add-a-local-server): run a program on your machine instead of connecting to a URL.
* [Edit `.mcp.json` directly](#edit-mcp-json-directly): write the JSON entry yourself instead of using the command.
* [Connect a server that requires sign-in](#connect-a-server-that-requires-sign-in): add a hosted server that needs a browser sign-in before its tools work.

### Find your configuration on disk

The `claude mcp add` command writes the server to one of three scopes, stored across two files, depending on the `--scope` flag. You don't need to edit these files directly, but knowing where they are helps with debugging and version control.

| Scope | File | Available to |
| :- | :- | :- |
| `local` | `~/.claude.json`, under the entry for this project | Only you, only this project. The default |
| `project` | `.mcp.json` in your project root | Everyone who clones the project |
| `user` | `~/.claude.json`, under the top-level `mcpServers` key | Only you, all projects |

The path to `~/.claude.json` differs in these cases:

* **On Windows**: `%USERPROFILE%\.claude.json`, typically `C:\Users\YourName\.claude.json`
* **With [`CLAUDE_CONFIG_DIR`](/docs/en/env-vars) set in your shell**: `.claude.json` inside that directory

Run `claude mcp get claude-code-docs` to see which scope contains a server's definition. For how the scopes interact when the same server is defined in more than one, see [Scope hierarchy and precedence](/docs/en/mcp#scope-hierarchy-and-precedence).

## Change server scope

A server's scope is fixed when you add it, so changing scope means removing the entry and re-adding it at the new one. Both cases below start by removing the local entry from the first walkthrough, so the server has only one definition. If you already removed it at the end of that walkthrough, skip this command:

```bash theme={null}
claude mcp remove claude-code-docs --scope local
```

### Use a server in all your projects

Re-add the server at `user` scope to make it active in every project you open, still private to you:

```bash theme={null}
claude mcp add --scope user --transport http claude-code-docs https://code.claude.com/docs/mcp
```

### Share a server with your team

Re-add the server at `project` scope, which writes to `.mcp.json` in the project root:

```bash theme={null}
claude mcp add --scope project --transport http claude-code-docs https://code.claude.com/docs/mcp
```

Commit `.mcp.json` to version control. Teammates who clone the repository and start Claude Code see a prompt to approve the server, then it connects for them too.

## Additional MCP server examples

The first walkthrough used a hosted server that connects without any sign-in. The examples below cover the other two common shapes, with the same add, check, use flow.

### Add a local server

A local stdio server is a program Claude Code starts as a subprocess on your machine, rather than a service it reaches over a URL. Use one for tools that need access to local resources like a browser, your filesystem, or a database socket.

The [Playwright MCP server](https://github.com/microsoft/playwright-mcp) is a good one to try: it gives Claude a browser it can navigate, click, and read, and it needs no account. It runs through `npx`, so it requires [Node.js](https://nodejs.org/en/download) 18 or later.

**1. Add the Playwright server**

Register the server with the command Claude Code should run to start it:

```bash theme={null}
claude mcp add playwright -- npx -y @playwright/mcp@latest
```

This command differs from the hosted example in three ways:

* There's no `--transport` flag, because local servers use the default `stdio` transport.
* Everything after the `--` separator is the command Claude Code runs to start the server.
* `-y` tells `npx` to install the package without prompting.

The command prints a confirmation like `Added stdio MCP server playwright with command: npx -y @playwright/mcp@latest to local config`, followed by a `File modified:` line showing the configuration file it wrote.

Playwright drives whichever Chrome is already installed on your machine. To use a different browser, append `--browser` with the browser name, for example `--browser firefox`, after `@playwright/mcp@latest`.

**2. Check the connection**

The `Added` confirmation means the entry was saved, not that the command runs. Check the connection:

```bash theme={null}
claude mcp list
```

The first check can show `✘ Failed to connect` while `npx` downloads the package, so wait a moment and run it again. Once the download finishes, the status changes to `✔ Connected`. If it still shows `✘ Failed to connect` after a couple of retries, see [Troubleshooting](#troubleshooting).

**3. Use the browser**

Give Claude a task that needs the browser:

```text wrap theme={null}
Use playwright to open https://example.com and tell me the page title
```

A browser window opens so you can watch it work, and the tool calls in Claude's output are labeled with the `playwright` server name and the action, like `browser_navigate`.

Try pointing it at your local dev server to check that a page still renders after a change, or have it walk through a bug report step by step.

### Connect a server that requires sign-in

Hosted services like Sentry, Linear, and Notion run their MCP servers behind OAuth: you add the server's URL, then sign in through your browser.

The steps below use Sentry as the example. To connect a different service, substitute its URL, which you can find in the [Anthropic Directory](/docs/en/mcp#find-and-build-mcp-servers) or the service's documentation.

**1. Add the server**

The `add` command is the same as for the docs server, with Sentry's URL:

```bash theme={null}
claude mcp add --transport http sentry https://mcp.sentry.dev/mcp
```

After adding, `claude mcp list` shows the server with `! Needs authentication`. That's expected: the next step completes the sign-in.

**2. Authenticate in your browser**

Start a Claude Code session and open the MCP panel:

```text wrap theme={null}
/mcp
```

Select `sentry` from the list, press Enter, and choose `Authenticate`. Your browser opens to Sentry's sign-in page. Approve the connection there.

Back in Claude Code, the server's status changes to connected. If sign-in fails or the browser doesn't open, see [Troubleshooting](#troubleshooting).

**3. Use the server**

Ask Claude something that needs the service, like `What Sentry projects do I have access to?`, and look for tool calls labeled with the `sentry` server name in its output.

Servers that authenticate with a static token instead of OAuth take the token at add time with `--header "Authorization: Bearer <token>"`. See the [GitHub example](/docs/en/mcp#example-connect-to-github-for-code-reviews) for a worked version.

## Edit .mcp.json directly

Every file in the [scope table](#find-your-configuration-on-disk) uses the same JSON format for server entries. This section edits `.mcp.json`, the project-scope file. It's the one most worth writing by hand because it's checked into the repository, where it doubles as configuration-as-code for your team.

Create `.mcp.json` in your project root. The example below defines both servers from this guide, the hosted docs server reached over HTTP and the Playwright server as a local `stdio` process:

```json theme={null}
{
  "mcpServers": {
    "claude-code-docs": {
      "type": "http",
      "url": "https://code.claude.com/docs/mcp"
    },
    "playwright": {
      "type": "stdio",
      "command": "npx",
      "args": ["-y", "@playwright/mcp@latest"]
    }
  }
}
```

The fields differ by server type:

* For HTTP servers, `url` is the endpoint Claude Code connects to.
* For stdio servers, `command` and `args` are the program it runs.

After saving the file, start a new Claude Code session in the project. Claude Code reads `.mcp.json` at startup.

If Claude Code asks you to approve the servers, approve them. If you dismissed the prompt, run `claude mcp reset-project-choices` and restart Claude Code to see it again. Then run `/mcp` and check that the servers show as connected. If one shows an error instead, see [Troubleshooting](#troubleshooting).

## Connect from other surfaces

This guide uses the `claude mcp` CLI commands, but every Claude Code surface can connect to MCP servers:

* **Claude Code desktop app**: add servers through the [Connectors UI](/docs/en/desktop#connect-external-tools).
* **Claude Desktop chat app**: a separate app from Claude Code. To copy servers from its `claude_desktop_config.json` into the CLI, run `claude mcp add-from-claude-desktop` on macOS or WSL.
* **VS Code**: see [Connect to external tools with MCP](/docs/en/vs-code-guide#connect-to-external-tools-with-mcp).
* **Cloud sessions**: outside a [project](/docs/en/claude-projects#what-threads-pick-up-from-your-repositories)'s threads, commit a `.mcp.json` to your repository; a session with one repository loads it. Cloud threads in a project use your claude.ai connectors instead. See [Edit .mcp.json directly](#edit-mcp-json-directly) and [What carries over from your setup](/docs/en/cloud-environments#what-carries-over-from-your-setup).
* **Claude.ai**: connectors you add at [claude.ai/customize/connectors](https://claude.ai/customize/connectors) load automatically in the CLI when you sign in with that account. See [Use MCP servers from Claude.ai](/docs/en/mcp#use-mcp-servers-from-claude-ai).

## Troubleshooting

If a server doesn't connect, check its status with `/mcp` inside a session or `claude mcp list` from your shell, then match the symptom below. The `/mcp` panel also lets you reconnect or authenticate without leaving the session.

> [accordion] /mcp shows No MCP servers
>
> Claude Code didn't find any servers for the current directory. The most common causes:
>
> * You ran `claude mcp add` from a different project. Local-scoped servers are tied to the project where you added them: the repository root, or the exact directory if you weren't in a git repository. Re-add the server from the project you're in now, or add it with `--scope user` so it isn't tied to a project.
> * You edited a configuration file at the wrong path. The correct files are `~/.claude.json` and `<project>/.mcp.json`. Claude Code doesn't read paths such as `~/.claude/.mcp.json`, `~/.claude/config/mcp.json`, `~/.claude/mcp.json`, or `%APPDATA%\Claude\mcp.json`. For user-scoped servers, run `claude mcp add --scope user`, which writes to the `mcpServers` key in `~/.claude.json`; for project-scoped servers, edit `.mcp.json` at the project root.
> * You wrote a malformed entry in `.mcp.json`. Claude Code skips that entry and still loads the others. Run `claude mcp list` from your shell and look for the parse warning, which names the offending field.

> [accordion] Status shows Failed to connect or Connection error
>
> Both statuses mean the server didn't start or the URL didn't respond. They can also appear for HTTP servers that reject the token you configured in `headers.Authorization`; a server that wants a token you haven't configured shows `! Needs authentication` instead, covered in [Connect a server that requires sign-in](#connect-a-server-that-requires-sign-in).
>
> Your first step depends on which status you see:
>
> * `Failed to connect`: start with the failure detail on the status itself. `claude mcp list` and `claude mcp get <name>` show the HTTP status or error code and any error text the server returned, which often names the problem directly, such as a missing header or a rejected token. Before v2.1.219, `Failed to connect` showed only the bare status, and you needed the curl and command checks later in this section to find the cause.
> * `Connection error`: Claude Code appends no detail to this status on any version, so go straight to the curl and command checks later in this section.
>
> If the detail points to a credential or URL, also check the warnings in the `claude mcp list` output. Claude Code flags config values with hidden leading or trailing whitespace, a common cause of authentication failures after pasting a token.
>
> If an HTTP server returns `404 Not Found`, Claude Code shows `MCP endpoint not found at <origin>. Check the URL in your MCP config.` when you select the server in `/mcp`. The message names the URL's origin, such as `https://mcp.example.com`, without its path, so run `claude mcp get <name>` to see the full URL you configured. Compare its path to the server's documented MCP endpoint path, then run `claude mcp remove <name>` and re-add with the correct URL. Before v2.1.219, the message included the URL's path as well, and before v2.1.191, a `404` showed a generic `Error POSTing to endpoint` message without the URL.
>
> For HTTP servers, confirm the URL is reachable from your machine:
>
> ```bash theme={null}
> curl -I https://mcp.sentry.dev/mcp
> ```
>
> In PowerShell, use `curl.exe` instead of `curl` so the request goes to the real curl binary rather than the `Invoke-WebRequest` alias.
>
> The response tells you which kind of problem you have:
>
> * A `404` or `405`: the server is up. Many MCP endpoints answer only POST requests, so this still confirms the URL is reachable from your machine.
> * A `401` or `403`: the server is up and you need to authenticate. Use the browser sign-in in [Connect a server that requires sign-in](#connect-a-server-that-requires-sign-in), or for servers that take a token instead, like GitHub's, pass it with `--header "Authorization: Bearer <token>"` on the `claude mcp add` command.
> * No response at all: check the URL and your network.
>
> For stdio servers, run the configured command directly in your terminal to see the underlying error. For the Playwright server from this guide, run:
>
> ```bash theme={null}
> npx -y @playwright/mcp@latest
> ```
>
> What happens next tells you where the problem is:
>
> * The command starts and waits for input: the server itself works.
>
>   Run `claude mcp get <name>` and confirm the command shown there matches what you just ran. If the command shown differs from what you typed, you likely omitted the `--` separator before the server command. Remove the server and re-add it with `--` in place. If you wrote `.mcp.json` by hand, check its syntax and location. Before v2.1.285, `claude mcp get` printed no `Command` line for a stdio entry saved without a `type` field, such as a hand-written `.mcp.json` entry. On those versions, run `claude mcp list` instead, which prints the command line either way.
> * The command errors: the message names what's missing, such as Node.js or a browser.

> [accordion] Connection timed out at startup
>
> The server took longer than the startup timeout. A stdio server's first run can be slow while `npx` downloads the package.
>
> Increase the limit with the [`MCP_TIMEOUT`](/docs/en/env-vars) environment variable, in milliseconds:
>
> ```bash theme={null}
> MCP_TIMEOUT=120000 claude
> ```
>
> In PowerShell, set the variable before the command on the same line:
>
> ```powershell theme={null}
> $env:MCP_TIMEOUT = "120000"; claude
> ```
>
> Before v2.1.299, some connections to HTTP servers that were up timed out at startup regardless of `MCP_TIMEOUT`. If you use one of those versions and an HTTP server that is up still times out after you raise the limit, [update Claude Code](/docs/en/setup#update-claude-code).

> [accordion] Server already exists
>
> You've already added a server with that name at the same scope. Either remove the existing entry first or choose a different name:
>
> ```bash theme={null}
> claude mcp remove claude-code-docs
> ```
>
> If the name exists at more than one scope, `remove` reports `exists in multiple scopes`. Pass `--scope` to choose which copy to delete, for example `claude mcp remove claude-code-docs --scope local`.

> [accordion] Server connects but no tools appear
>
> Run `/mcp` inside a session and select the server to see its tool list. If the list is empty, the server started but didn't register any tools, which usually means it's missing a required environment variable such as an API key.
>
> Pass the variable with `--env KEY=value` on `claude mcp add`, or in the `env` field of the server's `.mcp.json` entry. The server's documentation lists the variables it needs.
>
> Before v2.1.302, `/mcp` showed the status `tools fetch failed` for a server using [protocol revision 2026-07-28](/docs/en/mcp#mcp-client-runtimes) that left `resultType`, `ttlMs`, or `cacheScope` out of its replies. If you use one of those versions and a server shows that status, [update Claude Code](/docs/en/setup#update-claude-code).

> [accordion] Changes to .mcp.json don't take effect
>
> Claude Code reads `.mcp.json` at session start. Exit and restart the session after editing the file.
>
> If your servers still don't appear, run `claude mcp list` and look for a parse warning. Claude Code skips malformed entries and shows the offending field there.
>
> If you previously rejected the server when prompted, reset project approvals:
>
> ```bash theme={null}
> claude mcp reset-project-choices
> ```

> [accordion] OAuth sign-in fails or browser doesn't open
>
> Run `/mcp`, select the server, and choose `Authenticate` again. If the browser doesn't open automatically, copy the URL shown in the terminal and open it manually. See [Authenticate with remote MCP servers](/docs/en/mcp#authenticate-with-remote-mcp-servers) for fixed callback ports and pre-configured credentials.

## Next steps

With one server connected, explore the rest of what MCP enables:

* [Find more MCP servers](/docs/en/mcp#find-and-build-mcp-servers) in the Anthropic Directory
* [Share servers with your team](/docs/en/mcp#mcp-installation-scopes) using installation scopes
* [Manage MCP access for an organization](/docs/en/managed-mcp) with managed settings and policy controls
* [Reference MCP resources](/docs/en/mcp#use-mcp-resources) in prompts with @ mentions
* [Run MCP prompts as commands](/docs/en/mcp#use-mcp-prompts-as-commands) from the `/` menu
* [Build your own server](https://modelcontextprotocol.io/quickstart/server) with the MCP SDK