# How Claude remembers your project
Source: https://code.claude.com/docs/en/memory

Give Claude persistent instructions with CLAUDE.md or AGENTS.md files, and let Claude accumulate learnings automatically with auto memory.

Each Claude Code session begins with a fresh context window. CLAUDE.md files and auto memory carry knowledge across sessions:

* **CLAUDE.md files**: instructions you write to give Claude persistent context. Claude can also read a repository's [`AGENTS.md` files](#agents-md) in place of CLAUDE.md
* **Auto memory**: notes Claude writes itself based on your corrections and preferences

This page covers how to:

* [Write and organize CLAUDE.md files](#claude-md-files)
* [Use an existing AGENTS.md](#agents-md) as your project instructions
* [Scope rules to specific file types](#organize-rules-with-claude/rules/) with `.claude/rules/`
* [Configure auto memory](#auto-memory) so Claude takes notes automatically
* [Troubleshoot](#troubleshoot-memory-issues) when instructions aren't being followed

## CLAUDE.md vs auto memory

Use CLAUDE.md files when you want to guide Claude's behavior. Auto memory lets Claude learn from your corrections without manual effort.

| | CLAUDE.md files | Auto memory |
| :- | :- | :- |
| **Who writes it** | You | Claude |
| **What it contains** | Instructions and rules | Learnings and patterns |
| **Scope** | Project, user, or org | Per repository, shared across worktrees |
| **Loaded into** | Every session | Sessions with [auto memory on](#enable-or-disable-auto-memory), up to the first 200 lines or 25KB of [`MEMORY.md`](#how-it-works) |
| **Use for** | Coding standards, workflows, project architecture | Your preferences, corrections you give Claude, project context Claude can't derive from the code |

Subagents can also maintain their own auto memory. See [subagent configuration](/docs/en/sub-agents#enable-persistent-memory) for details.

Claude treats CLAUDE.md files and auto memory as context. They aren't enforced configuration. To block an action regardless of what Claude decides, use a [PreToolUse hook](/docs/en/hooks-guide) instead. The more specific and concise your instructions, the more consistently Claude follows them.

## CLAUDE.md files

CLAUDE.md files are markdown files that give Claude persistent instructions for a project, your personal workflow, or your entire organization. You write these files in plain text; Claude reads them at the start of every session. If your repository uses `AGENTS.md` instead, see [AGENTS.md](#agents-md).

### When to add to CLAUDE.md

Treat CLAUDE.md as the place you write down what you'd otherwise re-explain. Add to it when:

* Claude makes the same mistake a second time
* A code review catches something Claude should have known about this codebase
* You type the same correction or clarification into chat that you typed last session
* A new teammate would need the same context to be productive

Keep it to facts Claude should hold in every session: build commands, conventions, project layout, "always do X" rules. If an entry is a multi-step procedure or only matters for one part of the codebase, move it to a [skill](/docs/en/skills) or a [path-scoped rule](#organize-rules-with-claude/rules/) instead. The [extension overview](/docs/en/features-overview#build-your-setup-over-time) covers when to use each mechanism.

### Choose where to put CLAUDE.md files

CLAUDE.md files can live in several locations, each with a different scope. The table below lists them in load order, from broadest scope to most specific, so a project instruction appears in context after a user instruction.

| Scope | Location | Purpose | Use case examples | Shared with |
| - | - | - | - | - |
| **Managed policy** | • macOS: `/Library/Application Support/ClaudeCode/CLAUDE.md` • Linux and WSL: `/etc/claude-code/CLAUDE.md` • Windows: `C:\Program Files\ClaudeCode\CLAUDE.md` | Organization-wide instructions managed by IT/DevOps | Company coding standards, security policies, compliance requirements | All users in organization |
| **User instructions** | `~/.claude/CLAUDE.md`, or `CLAUDE.md` in the directory you set as [`CLAUDE_CONFIG_DIR`](/docs/en/env-vars#variables) | Personal preferences for all projects | Code styling preferences, personal tooling shortcuts | Only you (all projects) |
| **Project instructions** | `./CLAUDE.md` or `./.claude/CLAUDE.md`. See [AGENTS.md](#agents-md) for when `./AGENTS.md` loads instead of or alongside them | Team-shared instructions for the project | Project architecture, coding standards, common workflows | Team members via source control |
| **Local instructions** | `./CLAUDE.local.md` | Personal project-specific preferences; add to `.gitignore` | Your sandbox URLs, preferred test data | Only you (current project) |

CLAUDE.md and CLAUDE.local.md files in the directory hierarchy above the working directory are loaded at launch. Files in subdirectories load on demand. See [How CLAUDE.md files load](#how-claude-md-files-load) for when they load and the full resolution order.

For large projects, you can break instructions into topic-specific files using [project rules](#organize-rules-with-claude/rules/). Rules let you scope instructions to specific file types or subdirectories.

### Set up a project CLAUDE.md

A project CLAUDE.md can be stored in either `./CLAUDE.md` or `./.claude/CLAUDE.md`. Create this file and add instructions that apply to anyone working on the project: build and test commands, coding standards, architectural decisions, naming conventions, and common workflows. These instructions are shared through version control, so focus on project-level standards rather than personal preferences.

To confirm the file loaded, run [`/context all`](/docs/en/commands#all-commands) in a new session and check the list under **Memory files**.

> [!TIP]
>
> Run `/init` to generate a starting CLAUDE.md automatically. Claude analyzes your codebase and creates a file with build commands, test instructions, and project conventions it discovers. If a CLAUDE.md already exists, `/init` suggests improvements rather than overwriting it. Refine from there with instructions Claude wouldn't discover on its own.
>
> For an interactive multi-phase flow instead, set the `CLAUDE_CODE_NEW_INIT` environment variable to `1` before you run `/init`. Set it in your shell or in the `env` block of a settings file, as shown in [Set environment variables](/docs/en/env-vars#set-environment-variables). With it set, `/init` asks which artifacts to set up: CLAUDE.md files, skills, and hooks. It then explores your codebase with a subagent, fills in gaps via follow-up questions, and presents a reviewable proposal before writing any files. The variable only changes how `/init` runs, so you can leave it set.

### Write effective instructions

Claude treats CLAUDE.md files as context, not enforced configuration, so how you write instructions affects how reliably Claude follows them. Write instructions that are concrete enough to verify:

* "Use 2-space indentation" instead of "Format code properly"
* "Run `npm test` before committing" instead of "Test your changes"
* "API handlers live in `src/api/handlers/`" instead of "Keep files organized"

Keep your files short, organized, and consistent:

* **Size**: target under 200 lines per CLAUDE.md file. Longer files consume more context and reduce adherence. Move instructions that matter for only part of the codebase into [path-scoped rules](#path-specific-rules), which load only when Claude works with matching files. [Imports](#import-additional-files) help you organize a long file but don't reduce its context cost, because imported files load together with the CLAUDE.md that imports them.
* **Structure**: group related instructions under markdown headers and bullets. Organized sections are easier for Claude to follow than dense paragraphs.
* **Consistency**: if two instructions contradict each other, Claude may pick one arbitrarily. Review your CLAUDE.md files, nested CLAUDE.md files in subdirectories, and [`.claude/rules/`](#organize-rules-with-claude/rules/) periodically to remove outdated or conflicting instructions. To have Claude find them for you, [run a prompt audit](#audit-your-instruction-files).

#### Audit your instruction files

To have Claude check your instruction files for outdated or conflicting content, run `/doctor prompt-audit` in a session. Claude looks for problems such as instructions written for older models, references to files or commands that don't exist, and files that contradict each other. You get a report of findings with proposed edits, and nothing in your files changes until you ask Claude to apply them.

By default, the audit covers your CLAUDE.md, CLAUDE.local.md, and AGENTS.md files, plus the rules, skills, commands, subagents, and output styles under `.claude/` and `~/.claude/`. To audit one file or directory instead, pass its path, for example `/doctor prompt-audit .claude/skills/deploy`.

The audit runs through the bundled `/claude-api` skill. It's unavailable while that skill is turned off in [`skillOverrides`](/docs/en/skills#override-skill-visibility-from-settings) or with [`disableBundledSkills`](/docs/en/settings-reference#disablebundledskills). `/doctor prompt-audit` requires Claude Code v2.1.283 or later.

### Import additional files

CLAUDE.md files can import additional files using `@path/to/import` syntax. Imported files are expanded and loaded into context alongside the CLAUDE.md that references them.

Relative paths resolve relative to the file containing the import, not the working directory. Imported files can recursively import other files, with a maximum depth of four hops.

> [!NOTE]
>
> On Windows, write import paths with forward slashes, as in `@C:/Users/me/docs/api-conventions.md`. If you separate folders with backslashes, the file isn't loaded.

To import a file whose path contains spaces, put a backslash before each space. A path wrapped in quotes isn't imported at all, with or without the backslashes.

This import loads a file from a folder named `Design Docs`:

```text theme={null}
- API conventions @Design\ Docs/api-conventions.md
```

Import parsing skips Markdown code spans and fenced code blocks. To mention a path in your CLAUDE.md without importing it, wrap it in backticks: writing `` `@README.md` `` keeps the text literal, while `@README.md` outside backticks imports the file.

To pull in a README, package.json, and a workflow guide, reference them with `@` syntax in your CLAUDE.md:

```text theme={null}
See @README.md for project overview and @package.json for available npm commands for this project.

# Additional Instructions
- git workflow @docs/git-instructions.md
```

For private per-project preferences, create a `CLAUDE.local.md` file at the project root. Add it to your `.gitignore` so it isn't committed.

If you work across multiple git worktrees of the same repository, a gitignored `CLAUDE.local.md` only exists in the worktree where you created it. To share personal instructions across worktrees, import a file from your home directory instead:

```text theme={null}
# Individual Preferences
- @~/.claude/my-project-instructions.md
```

> [!WARNING]
>
> An import in a project-level memory file is external when its path resolves outside your working directory, like the home directory import above. The first time you start an interactive terminal session in a project with external imports, Claude Code shows an approval dialog listing the files. If you decline, the imports stay disabled and the dialog doesn't appear again.
>
> Claude Code shows the dialog to protect you from files other people commit to a shared project. User-scope memory files, such as `~/.claude/CLAUDE.md` and `~/.claude/rules/`, are files you wrote yourself. Except in [Cowork](https://claude.com/product/cowork) sessions on your desktop, Claude Code loads their imports without the dialog and trusts them like the rest of your personal configuration.

### How CLAUDE.md files load

Claude Code loads `CLAUDE.md` and `CLAUDE.local.md` from your current working directory and the directories above it. If you start in `/app`, put your instructions in `/app/CLAUDE.md` instead of `/CLAUDE.md`, because Claude Code skips the filesystem root when it checks parent directories.

All discovered files are concatenated into context rather than overriding each other. Across the directory tree, content is ordered from the highest directory down to your working directory, so instructions closer to where you launched Claude are read last. Within each directory, `CLAUDE.local.md` is appended after `CLAUDE.md`, so your personal notes are the last thing Claude reads at that level.

Claude also discovers `CLAUDE.md` and `CLAUDE.local.md` files in subdirectories under your current working directory. Instead of loading them at launch, Claude Code loads each one once Claude reads, writes, or edits another file in that subdirectory. Reading includes viewing the file with a Bash command that [counts as a read](/docs/en/tools-reference#edit-tool-behavior), such as `cat` or `head` on a single file. For files inside a worktree under `.claude/worktrees/`, see [Isolate subagents with worktrees](/docs/en/worktrees#isolate-subagents-with-worktrees).

For example, if your repository is `shop/` and you start Claude Code in `shop/api/`, the files load at two different times:

* **At launch**: Claude Code loads the repository-wide `shop/CLAUDE.md` first, then `shop/api/CLAUDE.md`, then your personal notes in `shop/api/CLAUDE.local.md`.
* **Later**: Claude Code loads `shop/api/tests/CLAUDE.md` once Claude reads, writes, or edits another file in `tests/`.

This diagram shows where each of those files is and when it loads:

![Diagram of nested directories shop, api, and tests. Starting in api loads three files at launch, top directory first. The file in tests loads once Claude reads, writes, or edits a file there.](https://mintcdn.com/claude-code/gL7ZNMqlDOLl_1GR/images/claude-md-load-order.svg?fit=max\&auto=format\&n=gL7ZNMqlDOLl_1GR\&q=85\&s=698853fa3c591719fc431f6c2481a59f)

If you work in a large monorepo where other teams' CLAUDE.md files get picked up, use [`claudeMdExcludes`](#exclude-specific-claude-md-files) to skip them. For the full layout of root and per-directory CLAUDE.md files and rules, see [Monorepos and large repos](/docs/en/large-codebases#layer-claude-md-files-by-directory).

Block-level HTML comments (`<!-- maintainer notes -->`) in CLAUDE.md files are stripped before the content is injected into Claude's context. Use them to leave notes for human maintainers without spending context tokens on them. Comments inside code blocks are preserved. When you open a CLAUDE.md file directly with the Read tool, comments remain visible.

#### Load from additional directories

The `--add-dir` flag gives Claude access to additional directories outside your main working directory. By default, CLAUDE.md files from these directories are not loaded.

To also load memory files from additional directories, set the `CLAUDE_CODE_ADDITIONAL_DIRECTORIES_CLAUDE_MD` environment variable:

```bash theme={null}
CLAUDE_CODE_ADDITIONAL_DIRECTORIES_CLAUDE_MD=1 claude --add-dir ../shared-config
```

The inline form sets the variable for that one launch in Bash or Zsh. To keep it on for every session, add it to the `env` block in `~/.claude/settings.json` as shown in [Set environment variables](/docs/en/env-vars#set-environment-variables).

With the variable set, Claude Code loads the additional directory's `CLAUDE.md`, `.claude/CLAUDE.md`, `CLAUDE.local.md`, and `.claude/rules/*.md` files except rules that set a [`paths` field](#path-specific-rules). `CLAUDE.local.md` is skipped if you exclude `local` from [`--setting-sources`](/docs/en/cli-reference).

### Organize rules with `.claude/rules/`

For larger projects, you can organize instructions into multiple files using the `.claude/rules/` directory. This keeps instructions modular and easier for teams to maintain. Rules can also be [scoped to specific file paths](#path-specific-rules), so they only load into context when Claude works with matching files, reducing noise and saving context space.

> [!NOTE]
>
> Rules load into context every session or when matching files are opened. For task-specific instructions that don't need to be in context all the time, use [skills](/docs/en/skills) instead, which only load when you invoke them or when Claude determines they're relevant to your prompt.

#### Set up rules

Place markdown files in your project's `.claude/rules/` directory. Each file should cover one topic, with a descriptive filename like `testing.md` or `api-design.md`. All `.md` files are discovered recursively, so you can organize rules into subdirectories like `frontend/` or `backend/`:

```text theme={null}
your-project/
├── .claude/
│   ├── CLAUDE.md           # Main project instructions
│   └── rules/
│       ├── code-style.md   # Code style guidelines
│       ├── testing.md      # Testing conventions
│       └── security.md     # Security requirements
```

Rules without [`paths` frontmatter](#path-specific-rules) are loaded at launch with the same priority as `.claude/CLAUDE.md`.

A subdirectory's `.claude/rules/` files load [on demand](#how-claude-md-files-load), like that subdirectory's CLAUDE.md.

Project rules are skipped if you exclude `project` from [`--setting-sources`](/docs/en/cli-reference). Before v2.1.211, rules that load on demand, including path-scoped rules and rules in nested `.claude/rules/` directories, loaded even when `project` was excluded.

#### Path-specific rules

Rules can be scoped to specific files using YAML frontmatter with the `paths` field. These conditional rules only apply when Claude is working with files matching the specified patterns.

```markdown theme={null}
---
paths:
  - "src/api/**/*.ts"
---

# API Development Rules

- All API endpoints must include input validation
- Use the standard error response format
- Include OpenAPI documentation comments
```

A path-scoped rule loads when Claude uses the Read, Write, or Edit tool on a matching file. It also loads when Claude views a matching file with a Bash command that [counts as a read](/docs/en/tools-reference#edit-tool-behavior), such as `cat` or `head` on a single file.

If Claude changes a matching file with a shell command such as `sed -i`, the path-scoped rule doesn't load. To give Claude the rule's instructions for those changes too, put the instructions in a rule that [loads when a session starts](#set-up-rules).

Each pattern in `paths` is relative to the rule's base directory:

* **Project rules**: the directory that contains the rule's `.claude` folder
* **[User-level rules](#user-level-rules)**: the session's [primary working directory](/docs/en/permissions#working-directories)

To have path-scoped rules load for files in a sibling git worktree, start Claude Code in that worktree or [move the session there with `/cd`](/docs/en/permissions#move-the-session-to-another-directory).

Use glob patterns in the `paths` field to match files by extension, directory, or any combination:

| Pattern | Matches |
| - | - |
| `**/*.ts` | `.ts` files anywhere under the base directory |
| `src/**/*` | All files under the base directory's `src/` |
| `*.md` | `.md` files anywhere under the base directory |
| `/*.md` | `.md` files directly in the base directory, not in subfolders |
| `src/components/*.tsx` | `.tsx` files directly in the base directory's `src/components/`, not in subfolders |

Glob syntax treats `[` as the start of a bracket expression such as `[abc]`. A pattern with a `[` that can't be read as a bracket expression, such as `photos [2024/**`, is invalid: it matches nothing, and the rule's other patterns keep working. To match a literal `[` in a file name, escape it inside single quotes, as in `'photos \[2024/**'`.

You can specify multiple patterns and use brace expansion to match multiple extensions in one pattern:

```markdown theme={null}
---
paths:
  - "src/**/*.{ts,tsx}"
  - "lib/**/*.ts"
  - "tests/**/*.test.ts"
---
```

Each brace group multiplies the number of expanded patterns: `src/*.{ts,tsx}` expands to two patterns, and `{a,b}/{c,d}/*.{ts,tsx}` to eight. To keep expansion bounded, a rule's whole `paths` list shares one budget of 1,000 expanded patterns and 4 MiB, and patterns without braces don't count against it.

Claude Code uses any pattern that would exceed the budget unexpanded, and its literal braces match no files.

#### Rule frontmatter reference

Configure a rule with YAML [frontmatter](/docs/en/glossary#frontmatter) between `---` markers at the top of the file. `paths` is the only field Claude Code reads from a rule; any other field is ignored without an error. Claude Code removes the frontmatter before loading the rule into context.

| Field | Required | Description |
| :- | :- | :- |
| `paths` | No | Glob patterns that [scope the rule to matching files](#path-specific-rules). Accepts a YAML list or a comma-separated string |

If the YAML between the markers doesn't parse, Claude Code ignores the frontmatter and loads the rule as if it had no `paths`. Run `claude --debug` to see the parse error.

#### Share rules across projects with symlinks

The `.claude/rules/` directory supports symlinks, so you can maintain a shared set of rules and link them into multiple projects.

Claude Code treats a symlink whose target is outside your working directory like an [external import](#import-additional-files). The linked rules don't load until you approve external imports for the project, and after that only the ones without a [`paths` field](#path-specific-rules) load. To load shared rules without that approval, keep them in [`~/.claude/rules/`](#user-level-rules), where they apply to every project on your machine.

This example links both a shared directory and an individual file:

```bash theme={null}
ln -s ~/shared-claude-rules .claude/rules/shared
ln -s ~/company-standards/security.md .claude/rules/security.md
```

If you point a `.claude/rules/` or `CLAUDE.md` symlink at a network path such as the UNC share `\\server\share` or a path under `/net` or `/Network`, the linked instructions don't load. Claude Code doesn't follow the link, because looking up such a path can contact the host it names. `\\wsl$` paths don't count as network paths.

#### User-level rules

Personal rules in `~/.claude/rules/` apply to every project on your machine. If you set [`CLAUDE_CONFIG_DIR`](/docs/en/env-vars#variables), keep them in the `$CLAUDE_CONFIG_DIR/rules/` folder instead. To keep using your existing rules, make that folder a symlink to `~/.claude/rules`.

Use personal rules for preferences you want in every project:

```text theme={null}
~/.claude/rules/
├── preferences.md    # Your personal coding preferences
└── workflows.md      # Your preferred workflows
```

Claude Code loads user-level rules before project rules, so a project rule appears later in Claude's context than a user rule. Neither set overrides the other: if a user rule and a project rule conflict, Claude may follow either one, so keep the two consistent.

### Manage CLAUDE.md for large teams

For organizations deploying Claude Code across teams, you can centralize instructions and control which CLAUDE.md files are loaded.

#### Deploy organization-wide CLAUDE.md

Organizations can deploy a centrally managed CLAUDE.md that applies to all users on a machine. Developers can [exclude other CLAUDE.md files](#exclude-specific-claude-md-files) with the `claudeMdExcludes` setting, but not this one. If a developer starts a session with CLAUDE.md loading turned off altogether, that session doesn't load the managed content either. Use the file for guidance, and enforce rules with [managed settings](/docs/en/managed-settings) such as `permissions.deny`.

**1. Create the file at the managed policy location**

* macOS: `/Library/Application Support/ClaudeCode/CLAUDE.md`
* Linux and WSL: `/etc/claude-code/CLAUDE.md`
* Windows: `C:\Program Files\ClaudeCode\CLAUDE.md`

**2. Deploy with your configuration management system**

Use MDM, Group Policy, Ansible, or similar tools to distribute the file across developer machines.

The `claudeMd` key lets you put managed CLAUDE.md content directly inside `managed-settings.json` instead of deploying a separate file.

**Scope**: all users on the machine, in any repository. For repository-specific guidance, commit a project CLAUDE.md instead.

**Precedence**: same as a managed CLAUDE.md file. Loads before user and project CLAUDE.md.

**Where it's honored**: managed and policy settings only. Setting `claudeMd` in user, project, or local settings has no effect.

The example below adds behavioral instructions directly in a managed settings file:

```json theme={null}
{
  "claudeMd": "Always run `make lint` before committing.\nNever push directly to main."
}
```

A managed CLAUDE.md and [managed settings](/docs/en/managed-settings) serve different purposes. Use settings for technical enforcement and CLAUDE.md for behavioral guidance:

| Concern | Configure in |
| :- | :- |
| Block specific tools, commands, or file paths | Managed settings: `permissions.deny` |
| Enforce sandbox isolation | Managed settings: `sandbox.enabled` |
| Environment variables and API provider routing | Managed settings: `env` |
| Login method and organization restrictions | Managed settings: `forceLoginMethod`, `forceLoginOrgUUID` |
| Code style and quality guidelines | Managed CLAUDE.md |
| Data handling and compliance reminders | Managed CLAUDE.md |
| Behavioral instructions for Claude | Managed CLAUDE.md |

Settings rules are enforced by the client regardless of what Claude decides to do. CLAUDE.md instructions shape Claude's behavior but are not a hard enforcement layer.

#### Exclude specific CLAUDE.md files

In large monorepos, ancestor CLAUDE.md files may contain instructions that aren't relevant to your work. The `claudeMdExcludes` setting lets you skip specific files by path or glob pattern. You can't exclude a [managed CLAUDE.md file](#deploy-organization-wide-claude-md) with `claudeMdExcludes`.

This example excludes a top-level CLAUDE.md and a rules directory from a parent folder. Add it to `.claude/settings.local.json` so the exclusion stays local to your machine:

```json theme={null}
{
  "claudeMdExcludes": [
    "**/monorepo/CLAUDE.md",
    "/home/user/monorepo/other-team/.claude/rules/**"
  ]
}
```

Patterns are matched against absolute file paths using glob syntax. You can configure `claudeMdExcludes` at any [settings layer](/docs/en/settings#where-settings-live): user, project, local, or managed policy. Arrays merge across layers.

To exclude a rules file you reach through a [symlink](#share-rules-across-projects-with-symlinks), whether the file or its directory is the link, write the pattern against either path: the file's path under `.claude/rules/` or its link target. A pattern that matches either path excludes the file. Before v2.1.239, only a pattern that matched the link target excluded the file.

## AGENTS.md

Claude Code can read [`AGENTS.md`](/docs/en/glossary#agents-md) as your project instructions, so a repository already set up for other coding agents works without adding a `CLAUDE.md`, an import, or a setting. This table shows what Claude reads by default for each combination of instruction files in your repository:

| Your repository has | Claude reads |
| :- | :- |
| An `AGENTS.md`, and no `CLAUDE.md` or `CLAUDE.local.md` in your working directory or above it | Your `AGENTS.md` |
| An `AGENTS.md` and a `CLAUDE.md` or `CLAUDE.local.md` in your working directory or above it | Your `CLAUDE.md` files only |
| A `CLAUDE.md` that already [imports `AGENTS.md`](#share-one-file-with-other-coding-tools) | Your `CLAUDE.md`, with `AGENTS.md` included through the import |

To change the default, for example to have Claude always read both files, read only `CLAUDE.md`, or read only your organization's managed instructions, [change the **Project instructions** setting](#choose-which-instruction-files-load).

> [!NOTE]
>
> Reading `AGENTS.md` directly requires Claude Code v2.1.277 or later. In some sessions Claude [can't read `AGENTS.md`](#when-agents-md-support-is-unavailable), so [import it from a `CLAUDE.md`](#share-one-file-with-other-coding-tools) there instead.

### When Claude Code reads AGENTS.md

By default, Claude reads `AGENTS.md` only when you have no `CLAUDE.md` in your working directory or above it. Here's which of your files count for that check:

* **Count, so Claude reads them instead of `AGENTS.md`**: a `CLAUDE.md`, `.claude/CLAUDE.md`, or `CLAUDE.local.md` in your working directory or a directory above it
* **Don't count, and keep loading alongside `AGENTS.md`**: your `~/.claude/CLAUDE.md`, your organization's managed `CLAUDE.md`, and `.claude/rules/` files

When none count, here's what Claude reads:

* **At session start**: every `AGENTS.md` and `.claude/AGENTS.md` in your working directory and the directories above it
* **As Claude works in subdirectories**: a subdirectory's `AGENTS.md`, when Claude opens a file there with the Read tool and that subdirectory has none of the three `CLAUDE.md` files of its own
* **Inside each `AGENTS.md`**: [`@path` imports](#import-additional-files) are expanded, [`claudeMdExcludes`](#exclude-specific-claude-md-files) patterns apply, and subagents that [start without project instructions](/docs/en/sub-agents#what-loads-at-startup) start without these files too
* **Not read**: `AGENTS.local.md`, `AGENTS.override.md`, or anything under a `.agents/` directory

> [!NOTE]
>
> Because `CLAUDE.local.md` counts, adding one to keep your own uncommitted instructions in a project that relies on `AGENTS.md` stops Claude from reading `AGENTS.md` for you. To keep your `CLAUDE.local.md` and still have Claude read `AGENTS.md`, set **Project instructions** to [`claude-md-and-agents-md`](#choose-which-instruction-files-load).

### Choose which instruction files load

To change which files Claude reads, type `/config` in a terminal session to open the settings panel, then set **Project instructions** to one of these values:

| Value | What Claude reads |
| :- | :- |
| `claude-md-or-agents-md` | Your `CLAUDE.md` files, or your `AGENTS.md` files when you have no `CLAUDE.md` or `CLAUDE.local.md` in your working directory or above it. This is the default |
| `claude-md-and-agents-md` | Your `CLAUDE.md` and `AGENTS.md` files together, each directory's `CLAUDE.md` files first and its `AGENTS.md` after them. Claude Code skips an `AGENTS.md` it has already loaded, so one that your `CLAUDE.md` imports or symlinks to isn't read twice |
| `claude-md` | Your `CLAUDE.md` files only |
| `managed-only` | Only the managed `CLAUDE.md` and [auto memory](#auto-memory) at launch. Your project, local, and user `CLAUDE.md` files, your `.claude/rules/` files, and every `AGENTS.md` are excluded. A subdirectory's `CLAUDE.md` and `.claude/rules/` files, and [path-scoped rules](#path-specific-rules), still load on demand |

You can also set the value in a settings file instead of `/config`. Add it to [`pluginConfigs`](/docs/en/settings-reference#pluginconfigs) under `cc-plugin-agents-md@builtin`, the ID of the built-in plugin that reads `AGENTS.md`. Claude Code reads the entry from `~/.claude/settings.json`, a `--settings` file, or [managed settings](/docs/en/managed-settings), and ignores it in project and local settings files. This example has Claude read both files:

```json settings.json theme={null}
{
  "pluginConfigs": {
    "cc-plugin-agents-md@builtin": {
      "options": { "instructionFiles": "claude-md-and-agents-md" }
    }
  }
}
```

Before v2.1.285, the plugin's ID was `agents-md@builtin`, and Claude Code ignored an entry under `cc-plugin-agents-md@builtin`. If earlier versions also read your settings file, use `agents-md@builtin` there. Claude Code v2.1.285 and later reads an entry under either ID.

Your change applies from the next message you send and in every new session.

### When AGENTS.md support is unavailable

In these sessions Claude reads `CLAUDE.md` files only, and **Project instructions** doesn't appear in the `/config` settings panel:

* You're on a Claude Code version before v2.1.277
* You used `/plugin` to disable the built-in plugin that reads `AGENTS.md`
* In some cases, it's your [first session after you upgrade](/docs/en/env-vars#first-session-after-an-install-or-upgrade) from v2.1.276 or earlier. Claude reads `AGENTS.md` from your next session on

Before v2.1.281, some sessions, such as those on Amazon Bedrock or with telemetry disabled, read `CLAUDE.md` files only. On those versions, update Claude Code. To give Claude your `AGENTS.md` in any of these sessions, [import it from a `CLAUDE.md`](#share-one-file-with-other-coding-tools).

### Where AGENTS.md differs from CLAUDE.md

An `AGENTS.md` that Claude reads through the **Project instructions** setting differs from a `CLAUDE.md` in these places:

| | `CLAUDE.md` | `AGENTS.md` read through the setting |
| :- | :- | :- |
| Directories you add with `--add-dir` while [`CLAUDE_CODE_ADDITIONAL_DIRECTORIES_CLAUDE_MD`](#load-from-additional-directories) is set | Their `CLAUDE.md` loads | Their `AGENTS.md` doesn't load |
| An `@path` import of a file outside your working directory | Claude Code asks you to approve [external imports](#import-additional-files) when an interactive terminal session starts | Loads only if you already approved external imports for this project, with no prompt |

### Remove an earlier AGENTS.md workaround

If you set Claude Code up to read `AGENTS.md` before it did so on its own, here's what to do with each common setup:

* **A `CLAUDE.md` containing `@AGENTS.md`**: you can leave it. Remove the `CLAUDE.md` if it contains nothing else, or keep it if some of your sessions [can't load `AGENTS.md` directly](#when-agents-md-support-is-unavailable).
* **A `CLAUDE.md` that tells Claude in words to read `AGENTS.md`**: Claude sees `AGENTS.md` only if it decides to open the file. Delete the `CLAUDE.md` so Claude reads `AGENTS.md` directly, or replace the sentence with an `@AGENTS.md` import.
* **A `CLAUDE.md` symlinked to `AGENTS.md`**: nothing, or delete the symlink. Either way Claude reads the content once.
* **A `SessionStart` hook that prints `AGENTS.md`**: remove it. Once Claude reads `AGENTS.md` directly, the hook adds a second copy to the context.

### Share one file with other coding tools

When Claude isn't reading your `AGENTS.md` directly, you can still keep it as the one file every tool shares by putting an `@AGENTS.md` import in a `CLAUDE.md` next to it. Do this when your project also has a `CLAUDE.md`, when you've set **Project instructions** to `claude-md`, or in sessions that [can't load `AGENTS.md`](#when-agents-md-support-is-unavailable).

Add any Claude-specific instructions below the import:

```markdown CLAUDE.md theme={null}
@AGENTS.md

## Claude Code

Use plan mode for changes under `src/billing/`.
```

If you don't need Claude-specific content, a symlink also works:

```bash theme={null}
ln -s AGENTS.md CLAUDE.md
```

The command prints no output on success. Before you choose the symlink over the import, check these constraints:

* **Editing**: Claude reads `CLAUDE.md` through the link, but the Edit and Write tools [refuse to write through a symlink](/docs/en/errors#refusing-after-a-symlink-changed), and the refusal directs Claude to edit the link's target, `AGENTS.md`, instead
* **Windows**: if you or anyone who clones the repository works on Windows, use the `@AGENTS.md` import instead. Creating a symlink there needs Administrator privileges or Developer Mode, and Git checks a committed symlink out as a plain text file unless `core.symlinks` is enabled, which leaves that clone with a one-line `CLAUDE.md` in place of your instructions

With either approach, run `/context all` in your next session and confirm `CLAUDE.md` appears under **Memory files**.

### Migrate instructions from other tools

Running [`/init`](/docs/en/commands#all-commands) reads other tools' instruction files and incorporates the relevant parts into the generated `CLAUDE.md`:

* Cursor rules in `.cursor/rules/` or `.cursorrules`
* Copilot rules in `.github/copilot-instructions.md`
* With `CLAUDE_CODE_NEW_INIT=1` set: `AGENTS.md`, `.devin/rules/`, `.windsurf/rules/` or `.windsurfrules`, and `.clinerules`

You can also run [`/import`](/docs/en/commands) to bring a supported coding agent's configuration into Claude Code, which appends a one-time copy of instruction files such as `AGENTS.md` to the matching `CLAUDE.md` and carries over MCP servers, commands, subagents, and skills.

## Auto memory

Auto memory lets Claude accumulate knowledge across sessions without you writing anything. As it works, Claude saves four kinds of notes for itself. Claude records the kind as a `type` field in the memory file's frontmatter:

* `user`: your role, expertise, and working preferences
* `feedback`: corrections you give Claude and approaches you confirm
* `project`: ongoing work, deadlines, and decisions that Claude can't derive from the code or git history
* `reference`: where to find information outside the project, such as an issue tracker or dashboard

Claude skips anything it can derive from the codebase, such as architecture, file paths, or debugging fixes. It also skips anything your CLAUDE.md files already say.

Claude doesn't save something every session. It decides what's worth remembering based on whether the information would be useful in a future conversation.

### Enable or disable auto memory

Auto memory is on by default in local sessions. Outside [Claude Tag](https://claude.com/docs/claude-tag/overview) sessions, a session in a [self-hosted environment](/docs/en/self-hosted-environments-configuration#how-each-session’s-config-is-assembled) runs with auto memory off by default.

To toggle it, open `/memory` in a session and use the auto memory toggle, which saves `autoMemoryEnabled` to your user settings at `~/.claude/settings.json`.

The toggle turns auto memory off but doesn't turn it back on in these sessions:

* A [background session](/docs/en/agent-view)
* A session that another Claude Code session started, such as when Claude runs `claude` through its Bash tool

While auto memory is off there, the toggle reads `off · can't be turned on here; use a session started outside Claude Code`. To turn auto memory back on, run `claude` directly in your terminal and use the `/memory` toggle in that session.

To turn it off for a single project's local sessions, add the `autoMemoryEnabled` setting to the project settings file [your sessions load](/docs/en/settings#where-claude-code-keeps-the-local-file-in-a-git-repository):

```json theme={null}
{
  "autoMemoryEnabled": false
}
```

To disable auto memory in local sessions via environment variable, set `CLAUDE_CODE_DISABLE_AUTO_MEMORY=1`.

### Storage location

Claude Code stores local auto memory at `~/.claude/projects/<project>/memory/`. The `<project>` path is derived from the git repository, so all worktrees and subdirectories within the same repo share one auto memory directory. Outside a git repo, the project root is used instead.

If you set [`CLAUDE_CODE_PROJECT_DIR_NAME`](/docs/en/sessions#name-the-project-directory-yourself) beside `CLAUDE_CONFIG_DIR`, Claude Code uses that name as the `<project>` directory under `<config dir>/projects/` instead, whichever repository you launch it in, so projects launched with that config directory share one auto memory directory. Requires Claude Code v2.1.234 or later.

To store auto memory in a different location, set `autoMemoryDirectory` in your `settings.json`. It is read from any [settings scope](/docs/en/settings#settings-precedence): user, project, local, policy, or `--settings`.

```json theme={null}
{
  "autoMemoryDirectory": "~/my-custom-memory-dir"
}
```

The value must be an absolute path or start with `~/`.

When you set it in a project's `.claude/settings.json` or `.claude/settings.local.json`, Claude Code honors it under the same [workspace trust rule as hooks in settings files](/docs/en/permissions#what-runs-before-you-trust-a-folder). While the [`permissions.blockReadsOutsideWorkingDirectories`](/docs/en/settings-reference#permissions-blockreadsoutsideworkingdirectories) setting is on, Claude Code doesn't load auto memory from a directory that a [repository-supplied settings file](/docs/en/permissions#when-your-local-settings-file-needs-trust) chooses, wherever that directory sits.

The directory contains a `MEMORY.md` index and one topic file per memory:

```text theme={null}
~/.claude/projects/<project>/memory/
├── MEMORY.md           # Index, one line per memory, loaded at session start
├── user_role.md        # One memory
├── feedback_testing.md # One memory
└── ...                 # Any other topic files Claude creates
```

`MEMORY.md` acts as an index of the memory directory. Claude reads and writes files in this directory throughout your session, using `MEMORY.md` to keep track of what's stored where.

Claude Code deletes old session transcripts after the [`cleanupPeriodDays`](/docs/en/settings-reference#cleanupperioddays) retention period, but excludes the memory files in the memory directory from that [retention sweep](/docs/en/claude-directory#cleaned-up-automatically). `MEMORY.md` and topic files stay until you or Claude edits or deletes them.

### How it works

While auto memory is on, the first 200 lines or 25KB of `MEMORY.md`, whichever comes first, load at session start. Claude keeps `MEMORY.md` concise by moving detailed notes into separate topic files.

After Claude writes to `MEMORY.md`, Claude Code measures the file against the 200-line and 25KB read limits. If the file is over a limit, the write still succeeds, but Claude Code returns an [error telling Claude to rewrite the index](/docs/en/errors#memory-index-is-over-its-read-limit).

> [!NOTE]
>
> This limit applies only to `MEMORY.md`. Claude Code skips a CLAUDE.md file over 4 MiB. Path-scoped rules and CLAUDE.md files in subdirectories have [a smaller per-file limit of their own](#claude-ignores-the-end-of-my-subdirectory-claude-md).

When you see messages like "Saved 2 memories" or "Recalled 2 memories", Claude is updating or reading its auto memory.

When Claude writes a memory file that begins with YAML frontmatter, Claude Code records the write time in a `modified` frontmatter field as an ISO 8601 timestamp. The timestamp shows how current the fact is, both to you and to Claude when it reads the memory back.

### Audit and edit your memory

Auto memory files on your machine are plain markdown you can edit or delete at any time. Run [`/memory`](#view-and-edit-with-%2Fmemory) to browse and open memory files from within a session. If `/memory` lists **View memories**, select that option to see or delete saved memories.

## View and edit with `/memory`

The `/memory` command lists your CLAUDE.md, CLAUDE.local.md, and other memory file locations across user and project scopes. The list includes user and project CLAUDE.md entries for files that don't exist yet. Select any file to open it in your editor. Selecting one that doesn't exist yet creates it first. You can also toggle auto memory on or off and open what Claude saved.

GUI editors such as VS Code open the file in a separate window, and you can keep using the session while it's open. Terminal editors such as Vim take over the terminal until you exit.

When you ask Claude to remember something, like "always use pnpm, not npm" or "remember that the API tests require a local Redis instance," Claude saves it to auto memory. To add instructions to CLAUDE.md instead, ask Claude directly, like "add this to CLAUDE.md," or edit the file yourself via `/memory`.

## Troubleshoot memory issues

These are the most common issues with CLAUDE.md and auto memory, along with steps to debug them.

### Claude isn't following my CLAUDE.md

CLAUDE.md content is delivered as a user message after the system prompt, not as part of the system prompt itself. Claude reads it and tries to follow it, but there's no guarantee of strict compliance, especially for vague or conflicting instructions.

These steps can help when Claude isn't following an instruction:

* Run `/context all` and check the list under **Memory files** to verify the CLAUDE.md and CLAUDE.local.md files that should load at launch. If one is missing there, Claude can't see it. Use `/memory` to open and edit the files.
* If an `Instruction file not loaded` notice appears, see [what it means and what to do about it](/docs/en/errors#instruction-file-not-loaded).
* A `CLAUDE.md` in a subdirectory of your working directory doesn't appear under **Memory files**, because it loads on demand rather than at launch. When it loads, a `Loaded` line with its path appears in the terminal. To test a new one, create it from your shell rather than asking Claude to write it, then ask Claude to read a file in that subdirectory.
* Check that the relevant CLAUDE.md is in a location that gets loaded for your session (see [Choose where to put CLAUDE.md files](#choose-where-to-put-claude-md-files)).
* If you set [`CLAUDE_CONFIG_DIR`](/docs/en/env-vars#variables), instruction files in `~/.claude` can stop loading in v2.1.347 or later. To keep your existing `CLAUDE.md` file loading, add `@~/.claude/CLAUDE.md` to `$CLAUDE_CONFIG_DIR/CLAUDE.md`.
* Make instructions more specific. "Use 2-space indentation" works better than "format code nicely."
* Look for conflicting instructions across CLAUDE.md files. If two files give different guidance for the same behavior, Claude may pick one arbitrarily.
* Check whether your instruction competes with guidance Claude Code adds on its own. If your CLAUDE.md sets commit or pull request rules, turn off the built-in ones with [`includeGitInstructions`](/docs/en/settings-reference#includegitinstructions) or change the attribution text with [`attribution`](/docs/en/settings-reference#attribution).

If the instruction is something that must run at a specific point, such as before every commit or after each file edit, write it as a [hook](/docs/en/hooks-guide) instead. Hooks execute as shell commands at fixed lifecycle events and apply regardless of what Claude decides to do.

For instructions you want at the system prompt level, use [`--append-system-prompt`](/docs/en/cli-reference#system-prompt-flags). You pass it at launch, so it's better suited to scripts and automation than interactive use. For how it behaves when you resume a conversation, see [System prompt flags in resumed conversations](/docs/en/cli-reference#system-prompt-flags-in-resumed-conversations).

> [!TIP]
>
> Use the [`InstructionsLoaded` hook](/docs/en/hooks#instructionsloaded) to log which `CLAUDE.md` and rules files are loaded, when they load, and why. This is useful for debugging path-specific rules or lazy-loaded files in subdirectories.

### My AGENTS.md isn't loading

If your repository has an `AGENTS.md` and Claude doesn't seem to know what it says, the usual cause is a `CLAUDE.md` somewhere on the project path. By default Claude reads `AGENTS.md` only when you have no `CLAUDE.md` or `CLAUDE.local.md` in your working directory or above it. Check these in order:

1. Look for a `CLAUDE.md`, `.claude/CLAUDE.md`, or `CLAUDE.local.md` in your working directory or a directory above it, other than your `~/.claude/CLAUDE.md`. If you find one, Claude reads it instead of `AGENTS.md` unless you set **Project instructions** to `claude-md-and-agents-md`.
2. Run `claude --version` and confirm v2.1.277 or later. Before v2.1.281, some sessions, such as those on Amazon Bedrock or with telemetry disabled, [couldn't load `AGENTS.md`](#when-agents-md-support-is-unavailable) either, so on those versions update to v2.1.281 or later.
3. Type `/config` in a terminal session to open the settings panel and confirm **Project instructions** isn't set to `claude-md` or `managed-only`. If you don't see the setting there at all, your session is one that [can't load `AGENTS.md`](#when-agents-md-support-is-unavailable).

To check whether Claude read your `AGENTS.md`, run `/memory` and look for its path in the list.

Before v2.1.280, `/memory` and `/context` didn't list an `AGENTS.md` that Claude read directly. On those versions, ask Claude what its project instructions say instead.

If you want to keep the `CLAUDE.md` you found, or your session can't load `AGENTS.md`, [add a `CLAUDE.md` next to your `AGENTS.md` that imports it](#share-one-file-with-other-coding-tools).

### I don't know what auto memory saved

Run `/memory` to open what Claude has saved. If you see the **Open auto-memory folder** option, select it to read, edit, or delete the [markdown files](#storage-location).

### My CLAUDE.md is too large

Files over 200 lines consume more context and may reduce adherence. Claude Code skips a file over 4 MiB. Use [path-scoped rules](#path-specific-rules) to load instructions only when Claude works with matching files, or trim content that isn't needed in every session. Splitting into [`@path` imports](#import-additional-files) helps organization but doesn't reduce context, since imported files load with the CLAUDE.md importing them.

In the terminal, you see a warning in `/status` when a CLAUDE.md, rules file, or `@path` import that loads at session start is too large. With a 200K context window, the warning starts at 40,000 characters per file. You also see a warning when files under that size add up past a combined limit.

The [`/doctor`](/docs/en/commands#all-commands) checkup proposes trims for a checked-in CLAUDE.md: it cuts content Claude can derive from the codebase, such as directory layouts, dependency lists, and architecture overviews, and keeps pitfalls, rationale, and conventions that differ from tool defaults.

> [!NOTE]
>
> Keep each path-scoped rules file within [its own per-file size limit](#claude-ignores-the-end-of-my-subdirectory-claude-md), because Claude receives only the start of a file that's over it.

### Claude ignores the end of my subdirectory CLAUDE.md

When a subdirectory `CLAUDE.md` or a rules file that loads on demand is over a per-file size limit, Claude receives only the start of it. That part ends with a note telling Claude to read the rest with the Read tool, and until Claude chooses to, the later instructions aren't in its context.

Check whether your file is over the limit, and shrink it if it is:

1. Confirm that the limit applies to your file. The limit applies to these files, which load on demand:
   * `CLAUDE.md` and `CLAUDE.local.md` in a subdirectory of the directory where you started Claude Code, and the files they [import](#import-additional-files) with `@path`
   * Rules files in a subdirectory's `.claude/rules/`
   * [Path-scoped rules](#path-specific-rules) in your project's `.claude/rules/` or in `~/.claude/rules/`
2. Find the limit for your session's [context window](/docs/en/model-config#extended-context):
   * **200K context window**: 40,000 characters
   * **1M context window**: 200,000 characters on Claude Opus 4.6 and Claude Sonnet 4.6, and 150,000 characters on later models
3. In Bash or Zsh, run `wc -m path/to/CLAUDE.md` to print your file's character count.
4. Compare the count with your limit:
   * **Over the limit**: trim the file, or move part of it into one or more rules files, which each count against the limit on their own
   * **Under the limit**: look for another cause under [Claude isn't following my CLAUDE.md](#claude-isn’t-following-my-claude-md)

Before v2.1.309, Claude Code didn't apply this limit to files that load on demand.

### Instructions seem lost after `/compact`

Project-root CLAUDE.md survives compaction: after `/compact`, Claude re-reads it from disk and re-injects it into the session. Rules with [`paths:` frontmatter](#path-specific-rules) load again on demand, and so do a subdirectory's CLAUDE.md and `.claude/rules/` files.

If an instruction disappeared after compaction, it was given only in conversation or is in a file that loads on demand and hasn't loaded again yet. Add conversation-only instructions to CLAUDE.md to make them persist. See [What survives compaction](/docs/en/context-window#what-survives-compaction).

See [Write effective instructions](#write-effective-instructions) for guidance on size, structure, and specificity.

## Related resources

* [Debug your configuration](/docs/en/debug-your-config): diagnose why CLAUDE.md or settings aren't taking effect
* [Skills](/docs/en/skills): package repeatable workflows that load on demand
* [Settings](/docs/en/settings): configure Claude Code behavior with settings files
* [Subagent memory](/docs/en/sub-agents#enable-persistent-memory): let subagents maintain their own auto memory