# Claude Code on mobile
Source: https://code.claude.com/docs/en/mobile

Start, monitor, and steer Claude Code tasks from your phone with the Claude app for iOS and Android.

The Claude app for [iOS](https://apps.apple.com/us/app/claude-by-anthropic/id6473753684) and [Android](https://play.google.com/store/apps/details?id=com.anthropic.claude) is a client for Claude Code sessions. From your phone you reach [cloud sessions](#start-and-monitor-cloud-sessions) and [projects](/docs/en/claude-projects) in the cloud, or a session running on your own machine through [Remote Control](#continue-a-local-session-with-remote-control).

## Get the app

**1. Download the Claude app**

Install the Claude app for [iOS](https://apps.apple.com/us/app/claude-by-anthropic/id6473753684) or [Android](https://play.google.com/store/apps/details?id=com.anthropic.claude). On an iPad, install the same iOS app.

> [!TIP]
>
> Run `/mobile` in a Claude Code session to show a QR code for [claude.ai/mobile](https://claude.ai/mobile), which opens the right app store for your phone. `/ios` and `/android` do the same thing.

**2. Sign in**

Sign in with the same claude.ai account you use for Claude Code, and the same organization if you belong to one. Cloud sessions and Remote Control require a claude.ai account, so they aren't reachable with an Anthropic Console API key or from a third-party provider such as Amazon Bedrock.

**3. Open the Code tab**

Tap **Code** in the app's navigation to reach your sessions, or open [claude.ai/code/new](https://claude.ai/code/new) on your phone to start a new Code session in the app. If the tabs show only icons, Code is the square with `< >` inside.

If you don't see the Code tab, your plan or organization may not include these features; see [availability by subscription plan](/docs/en/feature-availability#availability-by-subscription-plan).

If you see **Not available in this app** or **Not available in a mobile browser**, ask an [Owner](/docs/en/server-managed-settings#access-control) whether your organization [restricts access to the Claude mobile apps](https://support.claude.com/en/articles/18704443-restrict-access-to-claude-mobile-apps).

## Work from your phone

From the app you can start cloud sessions, open a project, or drive a Claude Code session running on your computer.

| Feature | What you connect to | When to use |
| :- | :- | :- |
| [Cloud sessions](/docs/en/claude-code-on-the-web) | A session on cloud infrastructure, Anthropic-managed by default | Your repository is on GitHub and the task should keep running after you put your phone away. See the [cloud quickstart](/docs/en/web-quickstart) to set up. |
| [Projects](/docs/en/claude-projects) | A conversation where Claude coordinates parallel threads of work and reports back | You have a stream of related work rather than one task and want to see which threads finished or need you. |
| [Remote Control](/docs/en/remote-control) | A Claude Code session running on your computer | The work needs your local filesystem, tools, or MCP servers. |

If your computer will be off, use cloud sessions or a project. Remote Control needs your machine on with Claude Code or the Desktop app running.

For more options, see [work when you are away from your terminal](/docs/en/platforms#work-when-you-are-away-from-your-terminal).

### Start and monitor cloud sessions

To start a cloud session with [GitHub connected](/docs/en/web-quickstart#connect-github), select a repository and branch from the Code tab, then describe the task and submit it.

Open a session in the app to check progress, answer Claude's questions, or steer it in a new direction. You can also tell Claude to [watch a pull request](/docs/en/claude-code-on-the-web#auto-fix-pull-requests) and fix CI failures or review comments as they arrive. To start a [voice call](/docs/en/desktop#talk-to-claude-in-a-voice-call), tap the voice button next to the microphone if you see it in the empty message box.

### Continue a local session with Remote Control

Remote Control connects the Claude app to a Claude Code session running on your machine, so code execution and filesystem access stay local while you drive the session from your phone. Start the session on your computer with `claude remote-control`, or run `/remote-control` in a session that's already open. Then scan the QR code the terminal can display, or open the Claude app, tap **Code**, and pick the session from the list. See [connect from another device](/docs/en/remote-control#connect-from-another-device) for each option.

When you add an attachment in the Claude app, it reaches the local session too:

* **Photos**: Claude sees attached photos directly as part of your message. Claude Code also saves each photo under `~/.claude/uploads/` and tells Claude the saved file path, so Claude can copy the image into files it creates.
* **Other files**: Claude Code downloads them to your machine and passes them to Claude as `@` file references.

For requirements, invocation modes, and troubleshooting, see the [Remote Control overview](/docs/en/remote-control).

### Get push notifications

When Remote Control is active, Claude can send push notifications to your phone when a long-running task finishes or when it needs a decision from you. You can also ask for one in your prompt, such as `notify me when the tests finish`. See [mobile push notifications](/docs/en/remote-control#mobile-push-notifications) for the two `/config` toggles and delivery troubleshooting.

To turn on push notifications for your projects, see [Get project notifications on your phone](/docs/en/claude-projects#get-project-notifications-on-your-phone).

### Start a session from a link

To send someone to the Claude mobile app's new-session page with a prompt, repository, branch, permission mode, or model filled in, add parameters to `https://claude.ai/code/new`.

This link opens the page with `acme/web-gateway` selected, Plan mode on, and a prompt in the box, ready to review and send:

```text theme={null}
https://claude.ai/code/new?repo=acme/web-gateway&mode=plan&q=Find%20why%20the%20deploy%20failed
```

URL-encode each value, with spaces written as `%20` rather than `+`.

| Parameter | Value |
| :- | :- |
| `q` | Text for the prompt box. The alias `prompt` is also accepted |
| `repo` | A GitHub repository to select, written `owner/name` |
| `branch` | A branch of that repository to select. Requires `repo` |
| `mode` | `plan` to select [Plan mode](/docs/en/permission-modes#analyze-before-you-edit-with-plan-mode), or `code` to select Accept edits mode for a cloud session and Manual mode for a [Remote Control](#continue-a-local-session-with-remote-control) session |
| `model` | A model ID such as `claude-sonnet-5-5`. The session runs on that model, and the default model of whoever opens the link doesn't change. Requires the Claude app for iOS, version 1.261109 or later, or for Android, version 1.261118 or later |

The app ignores `model` and keeps the person's default model in any of these cases:

* They can't choose the linked model in their model picker
* Their organization sets the model for them
* The linked model supports [Auto mode](/docs/en/permission-modes#eliminate-prompts-with-auto-mode) and their default model doesn't, because the app doesn't let a link give anyone access to Auto mode

On some Android accounts, the app also ignores `mode=code` and any linked model that doesn't support Auto mode.

If the app isn't installed, the link opens in the browser instead, which reads the [prefill parameters for claude.ai/code](/docs/en/web-quickstart#pre-fill-sessions) and ignores `branch`, `mode`, and `model`.

## Limitations

The mobile client covers most of what a session needs, with a few limitations:

* **Local-only commands**: commands such as `/resume` don't work from the app. The [Remote Control limitations](/docs/en/remote-control#limitations) list the commands that do work from mobile and how their behavior differs.
* **Permission modes**: cloud sessions offer Accept edits, Plan, and Auto, and Remote Control sessions offer Manual, Accept edits, Plan, and Auto. You can't select Bypass permissions from the app in either case. See [switch permission modes](/docs/en/permission-modes#switch-permission-modes) for when Auto is available.

## Related resources

* [Platforms and integrations](/docs/en/platforms): compare every surface Claude Code runs on
* [Use Claude Code in the cloud](/docs/en/claude-code-on-the-web): how cloud sessions run and how to move work to and from your terminal
* [Configure cloud environments](/docs/en/cloud-environments): network access levels, environment variables, and setup scripts for cloud sessions
* [Remote Control](/docs/en/remote-control): continue a local session from any device
* [Channels](/docs/en/channels): ask Claude something from your phone via Telegram, Discord, or iMessage while the work runs on your machine