# Overview
Source: https://code.claude.com/docs/en/overview

Claude Code is an agentic coding tool that reads your codebase, edits files, runs commands, and integrates with your development tools. Available in your terminal, IDE, desktop app, and browser.

Claude Code is an AI-powered coding assistant that helps you build features, fix bugs, and automate development tasks. It understands your entire codebase and can work across multiple files and tools to get things done.

## Get started

Claude Code runs on several surfaces: the terminal, IDE extensions, a desktop app, and the web. Choose one from the tabs below to get started. These surfaces work with a [Claude subscription](https://claude.com/pricing?utm_source=claude_code\&utm_medium=docs\&utm_content=overview_pricing). The Terminal CLI, VS Code, and JetBrains also support an [Anthropic Console](https://platform.claude.com/) account and [third-party providers](/docs/en/third-party-integrations).

> [tab] Terminal
>
> The full-featured CLI for working with Claude Code directly in your terminal. Edit files, run commands, and manage your entire project from the command line.
>
> To install Claude Code, open a terminal and run the command for your system. If you haven't used a terminal before, the [terminal guide](/docs/en/terminal-guide) shows how to open one and paste the command.
>
> > [tab] Native Install (Recommended)
> >
> > **macOS, Linux, WSL:**
> >
> > ```bash theme={null}
> > curl -fsSL https://claude.ai/install.sh | bash
> > ```
> >
> > On Windows, your prompt shows `PS C:\` when you're in PowerShell and `C:\` without the `PS` when you're in CMD.
> >
> > **Windows PowerShell:**
> >
> > ```powershell theme={null}
> > irm https://claude.ai/install.ps1 | iex
> > ```
> >
> > **Windows CMD:**
> >
> > ```batch theme={null}
> > curl -fsSL https://claude.ai/install.cmd -o install.cmd && install.cmd && del install.cmd
> > ```
> >
> > The install command shows no progress while it downloads Claude Code. When the installer finishes, open a new terminal window and run `claude --version`. A working installation prints a version number.
> >
> > If the install or `claude --version` fails, the fix depends on the error:
> >
> > * **`command not found` or `not recognized` for `claude`**: see [Verify your PATH](/docs/en/troubleshoot-install#verify-your-path).
> > * **`The token '&&' is not a valid statement separator`**: you're in PowerShell, so run the PowerShell command.
> > * **`'irm' is not recognized as an internal or external command`**: you're in CMD, so run the CMD command.
> > * **`syntax error near unexpected token '<'`, a `403`, or any other error**: see [Troubleshoot installation](/docs/en/troubleshoot-install#find-your-error) to match the error to a fix and for alternative install methods.
> >
> > [Git for Windows](https://git-scm.com/downloads/win) is recommended on native Windows so Claude Code can use the Bash tool. If Git for Windows is not installed, Claude Code uses PowerShell as the shell tool instead. WSL setups do not need Git for Windows.
> >
> > > [!NOTE]
> > >
> > > Native installations automatically update in the background to keep you on the latest version.
>
> > [tab] Homebrew
> >
> > ```bash theme={null}
> > brew install --cask claude-code
> > ```
> >
> > Homebrew offers two casks. `claude-code` tracks the stable release channel, which is typically about a week behind and skips releases with major regressions. `claude-code@latest` tracks the latest channel and receives new versions as soon as they ship.
> >
> > > [!NOTE]
> > >
> > > Homebrew installations do not auto-update. Run `brew upgrade claude-code` or `brew upgrade claude-code@latest`, depending on which cask you installed, to get the latest features and security fixes.
>
> > [tab] WinGet
> >
> > ```powershell theme={null}
> > winget install Anthropic.ClaudeCode
> > ```
> >
> > > [!NOTE]
> > >
> > > WinGet installations do not auto-update. Run `winget upgrade Anthropic.ClaudeCode` periodically to get the latest features and security fixes.
>
> You can also install with [apt, dnf, or apk](/docs/en/setup#install-with-linux-package-managers) on Debian, Fedora, RHEL, and Alpine.
>
> Then start Claude Code in any project. Replace `your-project` with the path to a project directory on your machine:
>
> ```bash theme={null}
> cd your-project
> claude
> ```
>
> Claude Code prompts you to log in on first use. If you've set the `ANTHROPIC_API_KEY` environment variable and you approve the key when Claude Code asks whether to use it, Claude Code skips the login prompt. [Continue with the Quickstart →](/docs/en/quickstart)
>
> > [!TIP]
> >
> > See [advanced setup](/docs/en/setup) for installation options, manual updates, or uninstallation instructions. Visit [installation troubleshooting](/docs/en/troubleshoot-install) if you hit issues.

> [tab] VS Code
>
> The VS Code extension provides inline diffs, @-mentions, plan review, and conversation history directly in your editor.
>
> * [Install for VS Code](vscode:extension/anthropic.claude-code)
> * [Install for Cursor](cursor:extension/anthropic.claude-code)
>
> Or search for "Claude Code" in the Extensions view (`Cmd+Shift+X` on Mac, `Ctrl+Shift+X` on Windows/Linux). After installing, open the Command Palette (`Cmd+Shift+P` / `Ctrl+Shift+P`), type "Claude Code", and select **Open in New Tab**.
>
> [Get started with VS Code →](/docs/en/vs-code#get-started)

> [tab] Desktop app
>
> A standalone app for running Claude Code outside your IDE or terminal. Review diffs visually, run multiple sessions side by side, schedule recurring tasks, and start cloud sessions.
>
> Download and install:
>
> * [macOS](https://claude.ai/api/desktop/darwin/universal/dmg/latest/redirect?utm_source=claude_code\&utm_medium=docs) (Intel and Apple Silicon)
> * [Windows](https://claude.ai/api/desktop/win32/x64/setup/latest/redirect?utm_source=claude_code\&utm_medium=docs) (x64)
> * [Windows ARM64](https://claude.ai/api/desktop/win32/arm64/setup/latest/redirect?utm_source=claude_code\&utm_medium=docs)
> * On Ubuntu or Debian, where the app is in beta, install it with apt by following the [Linux install instructions](/docs/en/desktop-linux)
>
> After installing, open Claude, sign in, and click the **Code** tab to start coding. The app includes Claude Code.
>
> [Learn more about the desktop app →](/docs/en/desktop-quickstart)

> [tab] Web
>
> Run Claude Code in your browser with no local setup. Kick off long-running tasks and check back when they're done, work on repos you don't have locally, or run multiple tasks in parallel. For a longer body of work, create a [project](/docs/en/claude-projects) and let Claude coordinate the parallel sessions for you. Available on desktop browsers and [the Claude app for iOS and Android](/docs/en/mobile).
>
> Start coding at [claude.ai/code](https://claude.ai/code).
>
> [Get started →](/docs/en/web-quickstart)

> [tab] JetBrains
>
> A plugin for IntelliJ IDEA, PyCharm, WebStorm, and other JetBrains IDEs with interactive diff viewing and selection context sharing.
>
> Install the [Claude Code plugin](https://plugins.jetbrains.com/plugin/27310-claude-code-beta-) from the JetBrains Marketplace and restart your IDE. The plugin requires the Claude Code CLI, installed separately; see the [JetBrains setup steps](/docs/en/jetbrains#installation).
>
> [Get started with JetBrains →](/docs/en/jetbrains)

## What you can do

Here are some of the ways you can use Claude Code:

> [accordion] Automate the work you keep putting off
>
> Claude Code handles the tedious tasks that eat up your day: writing tests for untested code, fixing lint errors across a project, resolving merge conflicts, updating dependencies, and writing release notes.
>
> ```bash theme={null}
> claude "write tests for the auth module, run them, and fix any failures"
> ```

> [accordion] Build features and fix bugs
>
> Describe what you want in plain language. Claude Code plans the approach, writes the code across multiple files, and verifies it works.
>
> For bugs, paste an error message or describe the symptom. Claude Code traces the issue through your codebase, identifies the root cause, and implements a fix. See [common workflows](/docs/en/common-workflows) for more examples.

> [accordion] Create commits and pull requests
>
> Claude Code works directly with git. It stages changes, writes commit messages, creates branches, and opens pull requests.
>
> ```bash theme={null}
> claude "commit my changes with a descriptive message"
> ```
>
> In CI, you can automate code review and issue triage with [GitHub Actions](/docs/en/github-actions) or [GitLab CI/CD](/docs/en/gitlab-ci-cd).

> [accordion] Connect your tools with MCP
>
> The [Model Context Protocol (MCP)](/docs/en/mcp) is an open standard for connecting AI tools to external data sources. With MCP, Claude Code can read your design docs in Google Drive, update tickets in Jira, pull data from Slack, or use your own custom tooling. The [MCP quickstart](/docs/en/mcp-quickstart) connects your first server end to end.

> [accordion] Customize with instructions, skills, and hooks
>
> [`CLAUDE.md`](/docs/en/memory) is a markdown file you add to your project root that Claude Code reads at the start of every session. Use it to set coding standards, architecture decisions, preferred libraries, and review checklists. If your repository already has an `AGENTS.md` for other coding agents, Claude Code [can read that](/docs/en/memory#agents-md) in place of a `CLAUDE.md`. Claude also builds [auto memory](/docs/en/memory#auto-memory) as it works, saving learnings across sessions without you writing anything.
>
> Create [skills](/docs/en/skills) to package repeatable workflows your team can share, like `/review-pr` or `/deploy-staging`.
>
> [Hooks](/docs/en/hooks) let you run shell commands before or after Claude Code actions, like auto-formatting after every file edit or running lint before a commit.

> [accordion] Run agents in parallel and build custom agents
>
> Spawn [multiple Claude Code agents](/docs/en/sub-agents) that work on different parts of a task simultaneously. A lead agent coordinates the work, assigns subtasks, and merges results.
>
> To run several full sessions in parallel and watch them from one screen, use [background agents](/docs/en/agent-view). For fully custom workflows, the [Agent SDK](/docs/en/agent-sdk/overview) lets you build your own agents powered by Claude Code's tools and capabilities, with full control over orchestration, tool access, and permissions.

> [accordion] Pipe, script, and automate with the CLI
>
> Claude Code is composable and follows the Unix philosophy. Pipe logs into it, run it in CI, or chain it with other tools:
>
> ```bash theme={null}
> # Analyze recent log output
> tail -200 app.log | claude -p "Slack me if you see any anomalies"
>
> # Automate translations in CI
> claude -p "translate new strings into French and raise a PR for review"
>
> # Bulk operations across files
> git diff main --name-only | claude -p "review these changed files for security issues"
> ```
>
> See the [CLI reference](/docs/en/cli-reference) for the full set of commands and flags.

> [accordion] Schedule recurring tasks
>
> Run Claude on a schedule to automate work that repeats: morning PR reviews, overnight CI failure analysis, weekly dependency audits, or syncing docs after PRs merge.
>
> * [Cloud scheduled tasks](/docs/en/routines), formerly routines, run in the cloud, so they keep running even when your computer is off. They can also trigger on API calls or GitHub events. Create them from the web, the Desktop app, or by running `/schedule` in the CLI.
> * [Desktop scheduled tasks](/docs/en/desktop-scheduled-tasks) run on your machine, with direct access to your local files and tools
> * [`/loop`](/docs/en/scheduled-tasks) repeats a prompt within a CLI session for quick polling

> [accordion] Work from anywhere
>
> Sessions aren't tied to a single surface. Move work between them as your context changes:
>
> * Step away from your desk and keep working from your phone or any browser with [Remote Control](/docs/en/remote-control)
> * Start a long-running task on the [web](/docs/en/claude-code-on-the-web) or the [Claude mobile app](/docs/en/mobile), then pull it into your terminal with `claude --teleport`. Teleport requires a claude.ai subscription.
> * Run `/desktop` to continue your current terminal session in the [Desktop app](/docs/en/desktop), where you can review diffs visually. The command requires a [supported platform and sign-in](/docs/en/desktop#coming-from-the-cli).
> * Route tasks from team chat on Team and Enterprise plans: mention `@Claude` in [Slack](https://claude.com/docs/claude-tag/overview) with a bug report and get a pull request back

## Use Claude Code everywhere

Each [surface](/docs/en/glossary#surface) connects to the same underlying Claude Code engine, so your repo's CLAUDE.md files, settings, and MCP servers work across all of them.

Beyond the [Terminal](/docs/en/quickstart), [VS Code](/docs/en/vs-code), [JetBrains](/docs/en/jetbrains), [Desktop](/docs/en/desktop), and [Web](/docs/en/claude-code-on-the-web) surfaces above, Claude Code integrates with CI/CD, chat, and browser workflows:

| What I want to do | Best option |
| - | - |
| Continue a local session from my phone or another device | [Remote Control](/docs/en/remote-control) |
| Push events from Telegram, Discord, iMessage, or my own webhooks into a session | [Channels](/docs/en/channels) |
| Start a task locally, continue on mobile | [`claude --cloud`](/docs/en/claude-code-on-the-web#from-terminal-to-cloud), then the [Claude mobile app](/docs/en/mobile) |
| Run Claude on a recurring schedule | [Cloud scheduled tasks](/docs/en/routines) or [Desktop scheduled tasks](/docs/en/desktop-scheduled-tasks) |
| Automate PR reviews and issue triage | [GitHub Actions](/docs/en/github-actions) or [GitLab CI/CD](/docs/en/gitlab-ci-cd) |
| Get automatic code review on every PR | [GitHub Code Review](/docs/en/code-review) |
| Route bug reports from Slack to pull requests | [Claude Tag](https://claude.com/docs/claude-tag/overview), on Team and Enterprise plans |
| Debug live web applications | [Chrome](/docs/en/chrome) |
| Build custom agents for your own workflows | [Agent SDK](/docs/en/agent-sdk/overview) |

## Next steps

Once you've installed Claude Code, these guides help you go deeper.

* [Quickstart](/docs/en/quickstart): walk through your first real task, from exploring a codebase to committing a fix
* [Store instructions and memories](/docs/en/memory): give Claude persistent instructions with CLAUDE.md files and auto memory
* [Common workflows](/docs/en/common-workflows) and [best practices](/docs/en/best-practices): patterns for getting the most out of Claude Code
* [Claude Academy](https://academy.claude.com/): free self-paced courses, including [Claude Code 101](https://academy.claude.com/courses/claude-code-101) and [Claude Code in Action](https://academy.claude.com/courses/claude-code-in-action)
* [A harness for every task](https://claude.com/blog/a-harness-for-every-task-dynamic-workflows-in-claude-code): how the Claude Code team uses [dynamic workflows](/docs/en/workflows) to orchestrate many subagents at once
* [Settings](/docs/en/settings): customize Claude Code for your workflow
* [Troubleshooting](/docs/en/troubleshooting): solutions for common issues
* [code.claude.com](https://code.claude.com/): demos, pricing, and product details