# Platforms and integrations
Source: https://code.claude.com/docs/en/platforms

Choose where to run Claude Code and what to connect it to. Compare the CLI, Desktop, VS Code, JetBrains, web, mobile, and integrations like Chrome, Slack, and CI/CD.

Claude Code runs the same underlying engine everywhere, but each surface is tuned for a different way of working. This page helps you pick the right platform for your workflow and connect the tools you already use.

## Where to run Claude Code

Choose a platform based on how you like to work and where your project lives. If your code is on a remote machine, run the CLI there or start an [SSH session](/docs/en/desktop-ssh) from Desktop.

| Platform | Best for | What you get |
| :- | :- | :- |
| [CLI](/docs/en/quickstart) | Terminal workflows, scripting, remote servers | Full feature set, [Agent SDK](/docs/en/headless), [computer use](/docs/en/computer-use) on macOS with a [supported plan](/docs/en/feature-availability#availability-by-subscription-plan), third-party providers |
| [Desktop](/docs/en/desktop) | Visual review, parallel sessions, managed setup | Diff viewer, app preview, [computer use](/docs/en/desktop#let-claude-use-your-computer) with a supported plan |
| [VS Code](/docs/en/vs-code) | Working inside VS Code without switching to a terminal | Inline diffs, integrated terminal, file context |
| [JetBrains](/docs/en/jetbrains) | Working inside IntelliJ, PyCharm, WebStorm, or other JetBrains IDEs | Diff viewer, selection sharing, terminal session |
| [Web](/docs/en/claude-code-on-the-web) | Long-running tasks that don't need much steering, or work that should continue when you're offline | Cloud, Anthropic-managed by default; continues after you disconnect |
| [Mobile](/docs/en/mobile) | Starting and monitoring tasks while away from your computer | Cloud sessions from the Claude app for iOS and Android, [Remote Control](/docs/en/remote-control) for local sessions |

The CLI is the most complete surface for terminal-native work: scripting and the Agent SDK are CLI-only. Desktop and the IDE extensions trade some CLI-only features for visual review and tighter editor integration. You can mix surfaces on the same project. Local sessions in the CLI, Desktop, and the IDE extensions read the same settings, `CLAUDE.md`, and `.mcp.json` files.

Third-party providers work in the CLI, [VS Code](/docs/en/vs-code#use-third-party-providers), and [JetBrains](/docs/en/feature-availability#features-available-on-every-provider), which runs the CLI in your IDE's terminal. [Desktop](/docs/en/desktop) can [connect through an LLM gateway](/docs/en/llm-gateway-connect#desktop-app). To run Desktop's Code tab on a supported cloud provider, such as [Amazon Bedrock](/docs/en/amazon-bedrock) or [Claude Platform on AWS](/docs/en/claude-platform-on-aws), use [Claude Desktop on 3P](https://claude.com/docs/third-party/claude-desktop/overview).

## Connect your tools

Integrations let Claude work with services outside your codebase.

| Integration | What it does | Use it for |
| :- | :- | :- |
| [Chrome](/docs/en/chrome) | Controls your browser with your logged-in sessions | Testing web apps, filling forms, automating sites without an API |
| [GitHub Actions](/docs/en/github-actions) | Runs Claude in your CI pipeline | Automated PR reviews, issue triage, scheduled maintenance |
| [GitLab CI/CD](/docs/en/gitlab-ci-cd) | Same as GitHub Actions for GitLab | CI-driven automation on GitLab |
| [Code Review](/docs/en/code-review) | Reviews every PR automatically | Catching bugs before human review |
| [Claude Tag](https://claude.com/docs/claude-tag) | Runs `@Claude` as your organization's shared identity with admin-configured access | Shared team access on Team and Enterprise plans |

For integrations not listed here, [MCP servers](/docs/en/mcp) and [connectors](/docs/en/desktop#connect-external-tools) let you connect almost anything: Linear, Notion, Google Drive, or your own internal APIs.

## Work when you are away from your terminal

Claude Code offers several ways to work when you're not at your terminal. They differ in what triggers the work, where Claude runs, and how much you need to set up.

| | Trigger | Claude runs on | Setup | Best for |
| :- | :- | :- | :- | :- |
| [Remote Control](/docs/en/remote-control) | Start or drive a session from [claude.ai/code](https://claude.ai/code) or the Claude mobile app | Your machine (CLI, Desktop, or VS Code) | Run [`claude remote-control` or `/remote-control`](/docs/en/remote-control#start-a-remote-control-session) | Steering in-progress work from another device |
| [Channels](/docs/en/channels) | Push events from a chat app like Telegram or Discord, or your own server | Your machine (CLI) | [Install a channel plugin](/docs/en/channels#quickstart) or [build your own](/docs/en/channels-reference) | Reacting to external events like CI failures or chat messages |
| [Self-hosted environments](/docs/en/self-hosted-environments) | Start a [cloud session](/docs/en/claude-code-on-the-web) and pick your organization's environment | Your organization's infrastructure | [Deploy runners](/docs/en/self-hosted-environments-quickstart), on Team and Enterprise plans | Cloud sessions that must run inside your network |
| [SSH sessions](/docs/en/desktop-ssh) | Start a session from the **Code** tab in [Claude Desktop](/docs/en/desktop) and pick your remote machine | A machine that you can log in to with `ssh`, such as a dev box or a cloud VM | [Add an SSH connection](/docs/en/desktop-ssh#connect-to-a-remote-machine-and-start-a-session) | Code on a remote machine, or tasks that [can keep running](/docs/en/desktop-ssh#leave-a-task-running) after you close your laptop |
| [Scheduled tasks](/docs/en/scheduled-tasks) | Set a schedule | [CLI](/docs/en/scheduled-tasks), [Desktop](/docs/en/desktop-scheduled-tasks), or [cloud](/docs/en/routines) | Pick a frequency | Recurring automation like daily reviews |

If you're not sure where to start, [install the CLI](/docs/en/quickstart) and run it in a project directory. If you'd rather not use a terminal, [Desktop](/docs/en/desktop-quickstart) gives you the same engine with a graphical interface.

## Related resources

### Platforms

* [CLI quickstart](/docs/en/quickstart): install and run your first command in the terminal
* [Desktop](/docs/en/desktop): visual diff review, parallel sessions, and computer use
* [VS Code](/docs/en/vs-code): the Claude Code extension inside your editor
* [JetBrains](/docs/en/jetbrains): the extension for IntelliJ, PyCharm, and other JetBrains IDEs
* [Web](/docs/en/claude-code-on-the-web): cloud sessions from your browser at claude.ai/code that keep running when you disconnect
* [Projects](/docs/en/claude-projects): one conversation where Claude coordinates many cloud sessions for a body of work and reports back
* [Mobile](/docs/en/mobile): the Claude app for [iOS](https://apps.apple.com/us/app/claude-by-anthropic/id6473753684) and [Android](https://play.google.com/store/apps/details?id=com.anthropic.claude) for starting and monitoring tasks while away from your computer

### Integrations

* [Chrome](/docs/en/chrome): automate browser tasks with your logged-in sessions
* [Computer use](/docs/en/computer-use): let Claude open apps and control your screen on macOS
* [GitHub Actions](/docs/en/github-actions): run Claude in your CI pipeline
* [GitLab CI/CD](/docs/en/gitlab-ci-cd): the same for GitLab
* [Code Review](/docs/en/code-review): automatic review on every pull request
* [Claude Tag](https://claude.com/docs/claude-tag): run `@Claude` as your organization's shared identity on Team and Enterprise plans

### Remote access

* [Remote Control](/docs/en/remote-control): drive a running session from your phone or browser
* [SSH sessions](/docs/en/desktop-ssh): run Claude Code on a remote machine from the desktop app
* [Channels](/docs/en/channels): push events from chat apps or your own servers into a session
* [Scheduling options](/docs/en/scheduled-tasks#compare-scheduling-options): run prompts on a recurring schedule