# PR Steward
Source: https://code.claude.com/docs/en/pr-steward

Let PR Steward push fixes to your GitHub pull requests for failing checks, merge conflicts, and review feedback

PR Steward is an agent that works on your team's open GitHub pull requests. It pushes commits to address review feedback, and attempts to fix failing checks and resolve merge conflicts. With it on, you can open a pull request and start your next change while PR Steward works on the failing checks, conflicts, and review comments that follow. It's in public beta on Team and Enterprise plans.

> [!TIP]
>
> To turn on PR Steward, follow [Set up PR Steward](/docs/en/pr-steward-setup), which requires an Owner role or the [Claude Ship Admin permission](/docs/en/claude-ship#delegate-claude-ship-administration) in your Claude organization.

PR Steward picks up a problem on GitHub, works on it in a cloud session, and reports back on the pull request:

![Diagram of PR Steward: a failing check, review comment, or merge conflict goes to PR Steward in a cloud session, and its commits and replies appear on GitHub.](https://mintcdn.com/claude-code/YB7cfQ3GGHWloF2k/images/pr-steward-flow.svg?fit=max\&auto=format\&n=YB7cfQ3GGHWloF2k\&q=85\&s=a5b5e575774aafae25ddc3ca868108a1)

To stop PR Steward on a pull request, remove the `claude-pr-steward-watching` label or [comment `@claude stop`](/docs/en/pr-steward-pull-requests#start-or-stop-pr-steward-on-one-pull-request).

Steward is designed not to approve or merge pull requests. Use branch protection to require the approvals you want before anything merges. See [Limits on approvals and merges](/docs/en/pr-steward-security#limits-on-approvals-and-merges).

## What PR Steward does on a pull request

While PR Steward watches a pull request, it pushes commits and replies to comments without asking first, and the pull request has the `claude-pr-steward-watching` label. See [what PR Steward adds to a pull request](/docs/en/pr-steward-pull-requests#what-pr-steward-adds-to-a-pull-request).

### When PR Steward starts

In a repository where PR Steward is set to **On**, it starts when you open a pull request, reopen one, or mark a draft as ready for review. It also starts at the next push to an open pull request that it hasn't started on before. On a bot's pull request, it starts automatically only [after a check fails](/docs/en/pr-steward-setup#when-pr-steward-starts-on-pull-requests-from-bots).

PR Steward skips drafts, pull requests from forks, and pull requests opened by someone without write access to the repository. It skips a bot's pull requests unless the repository is on github.com, is set to **On**, and [lists the bot](/docs/en/pr-steward-setup#run-pr-steward-on-pull-requests-from-bots). An Owner or Claude Ship admin can [change the repository's setting](/docs/en/pr-steward-setup#choose-when-pr-steward-starts-in-each-repository) so that PR Steward includes drafts, or normally starts only when someone asks it to.

### What PR Steward fixes

PR Steward works on failing checks, merge conflicts, review feedback, and the Claude Approvals check:

* **A failing check**: attempts a fix when the cause is in code that the pull request touches
* **A merge conflict**: attempts to merge the base branch in and resolve the conflicts
* **A person's review comment**: attempts small, specific changes and replies to the comment. Can reply without pushing when the request is large or about the design
* **A review bot's finding**: works on the findings that [Code Review](/docs/en/code-review) marks **Important**. For other bots, works on lint findings and bugs
* **The [Claude Approvals](/docs/en/approvals) check**: where the check waits for something that a commit can fix, such as open Code Review findings, works on that. Where the check waits for people's approvals, leaves it. After PR Steward pushes, the check can [ask for approvals again](/docs/en/approvals-policy#earlier-approvals-after-a-new-push)

### Stop or limit PR Steward

To stop PR Steward on one pull request, remove the `claude-pr-steward-watching` label or [comment `@claude stop`](/docs/en/pr-steward-pull-requests#start-or-stop-pr-steward-on-one-pull-request). To turn off or limit PR Steward on the pull requests that you open later, go to [**PR Steward**](https://claude.ai/settings/claude-code#pr-steward) in **Settings > Code** on claude.ai.

## Decide whether PR Steward fits your team

PR Steward is one of the [Claude Ship](/docs/en/claude-ship) agents, alongside Code Review and Claude Approvals. Before you turn it on, compare it with auto-fix and `/steward`, check that your organization qualifies, and see how it's billed.

### How PR Steward differs from auto-fix and /steward

[Auto-fix](/docs/en/claude-code-on-the-web#auto-fix-pull-requests) and the [`/steward` command](/docs/en/ship-command#start-a-watch-with-%2Fsteward) also work on failing checks and review comments. They run in your own sessions, and they act as you and count against your own usage. PR Steward acts as the [Claude GitHub App](https://github.com/apps/claude) and bills your organization.

If you ask to auto-fix a pull request that PR Steward is watching, the request fails. See [Auto-fix is unavailable](/docs/en/pr-steward-troubleshooting#auto-fix-is-unavailable).

### Availability

PR Steward works with repositories on github.com or a connected [GitHub Enterprise Server](/docs/en/github-enterprise-server) instance on port 443. You need a Claude organization on a [Team or Enterprise plan](/docs/en/feature-availability#features-that-require-a-claude-subscription).

PR Steward isn't available to organizations with [Zero Data Retention](/docs/en/zero-data-retention) enabled, the [HIPAA configuration](/docs/en/hipaa-setup) applied, or customer-managed encryption keys.

### What PR Steward costs

PR Steward's usage is billed by tokens to your organization's [usage credits](https://support.claude.com/en/articles/12429409-extra-usage-for-paid-claude-plans). It has no spend limit of its own until you [set one](/docs/en/pr-steward-setup#set-pr-steward’s-spend-limits), which takes an Owner role.

## Next steps

* [Set up PR Steward](/docs/en/pr-steward-setup)
* [Work with PR Steward](/docs/en/pr-steward-pull-requests) on your pull requests
* [What PR Steward can access](/docs/en/pr-steward-security)
* [Troubleshoot PR Steward](/docs/en/pr-steward-troubleshooting)