# Work with PR Steward on a pull request
Source: https://code.claude.com/docs/en/pr-steward-pull-requests

See what PR Steward adds to your GitHub pull request, give it instructions, start or stop it with a comment or a label, and limit what it does for you

[PR Steward](/docs/en/pr-steward) is an agent that works on the GitHub pull requests that you open, in repositories where it's on. It pushes commits to address review feedback, and attempts to fix failing checks and resolve merge conflicts.

You can [tell it what to work on](#change-what-pr-steward-does) or [turn it off for yourself](#turn-off-or-limit-pr-steward-on-all-your-pull-requests). To stop it on one pull request, remove the `claude-pr-steward-watching` label, or comment `@claude stop`.

## What PR Steward adds to a pull request

On github.com, PR Steward posts its comments as `claude[bot]`, the account of the [Claude GitHub App](https://github.com/apps/claude).

PR Steward adds these labels, comments, and commits to a pull request:

![Diagram of what PR Steward leaves on a pull request: the claude-pr-steward-watching label while PR Steward watches, a comment headed Claude PR Steward when it first starts, progress comments before and after a piece of work, and ordinary commits on your branch by Claude.](https://mintcdn.com/claude-code/YB7cfQ3GGHWloF2k/images/pr-steward-pull-request.svg?fit=max\&auto=format\&n=YB7cfQ3GGHWloF2k\&q=85\&s=2c8616824d830b668e74be663f7b05bc)

PR Steward adds each one at these times:

| What PR Steward adds | When |
| :- | :- |
| The `claude-pr-steward-watching` label | While it watches the pull request |
| The `claude-pr-steward-is-working` label | While it works |
| A comment headed **Claude PR Steward** | When it first starts on the pull request |
| A progress comment | Before and after a piece of work |
| Commits whose author and committer are `Claude <noreply@anthropic.com>` | When it pushes a fix |

To [undo a push](#undo-a-fix-that-pr-steward-pushed), find the commits to revert in the progress comment after that push. If you [muted PR Steward's comments](#mute-pr-steward’s-comments), look for the fix in the pull request's commit list.

### Example of a fix for a failing check

In this example, you open a pull request in a repository where PR Steward starts by itself, and a test of the code that you changed fails. Claude writes the progress comments, so their wording varies.

1. **PR Steward starts**: it adds the `claude-pr-steward-watching` label and posts a first comment. The emoji and the opening words change from one pull request to the next, and the rest reads like this:

   ```text wrap theme={null}
   🛠️ Claude PR Steward — On it. I'll chase down CI failures, work through review comments, and push fixes until it's green. Ask me anything in a comment and I'll answer or take action. I'll check for a steward skill at .claude/skills/steward/SKILL.md for any repo-specific behavior I should follow.

   Remove the claude-pr-steward-watching label any time to take over.

   React with 👍 or 👎 to provide feedback · Settings
   ```

2. **The test fails**: PR Steward adds the `claude-pr-steward-is-working` label and says what it plans to do:

   ```text wrap theme={null}
   The unit-tests check failed on test_parse_date. I'll find the cause and push a fix.

   – Claude PR steward · Settings
   ```

3. **PR Steward pushes a fix**: PR Steward can wait before it pushes, for example while other checks are still running, and says so in a comment. Then a commit by `Claude <noreply@anthropic.com>` appears on your branch. A second progress comment says what changed and how to undo it:

   ```text wrap theme={null}
   Pushed a1b2c3d: parse_date now accepts a date with no time zone, which is the case that test_parse_date covers. To undo it, revert a1b2c3d, or remove the claude-pr-steward-watching label to stop me entirely.

   – Claude PR steward · Settings
   ```

4. **The work ends**: PR Steward removes the `claude-pr-steward-is-working` label and continues to watch the pull request

## Change what PR Steward does

PR Steward starts from [default instructions](#default-instructions-for-pr-steward) on how to handle failing checks, review comments, and the base branch. You can change what it does for one pull request, for every pull request that you open, or for a whole repository:

* **For one pull request that you opened**: [start a comment with `@claude`](#give-pr-steward-instructions-in-a-comment) on that pull request
* **For every pull request that you open**: in your settings on claude.ai, [turn it off or limit it](#turn-off-or-limit-pr-steward-on-all-your-pull-requests), [choose what it works on](#choose-what-pr-steward-works-on), or [enter instructions](#save-pr-steward-instructions-for-every-pull-request-you-open)
* **For everyone's pull requests in a repository**: [save a file at `.claude/skills/steward/SKILL.md`](#save-pr-steward-instructions-for-everyone-in-a-repository) in that repository

### Default instructions for PR Steward

PR Steward's default instructions are instructions to Claude, so they describe what PR Steward aims to do.

With no instructions from you, PR Steward follows defaults such as these:

| Work | By default |
| :- | :- |
| Failing checks | Fixes and pushes when the failure is in code that the pull request touches |
| Flaky checks | Re-runs a failed job once, when the job failed before any test ran or passed earlier on the same commit |
| Base branch | Merges the base branch into yours when there's a conflict. Can also merge it when your branch is behind |
| Lockfiles and generated files | Regenerates them |
| Small review requests, such as a rename or an added test | Pushes the change and resolves the thread |
| Large or design-level review requests | Replies, and doesn't push or resolve the thread, unless the reviewer says which change to make |
| Code Review's optional findings | Replies and resolves the thread. Doesn't push for these alone |
| Choice of approach | Picks one itself, and doesn't ask you which to take |

To change most of these defaults for everyone's pull requests in a repository, [save instructions at `.claude/skills/steward/SKILL.md`](#save-pr-steward-instructions-for-everyone-in-a-repository) in that repository.

### Give PR Steward instructions in a comment

On a pull request that you opened, start a comment with `@claude` and say what you want.

This comment asks PR Steward to fix one kind of failure:

```text theme={null}
@claude only fix the lint failures. I'm still working on the tests.
```

### Turn off or limit PR Steward on all your pull requests

Go to [**PR Steward**](https://claude.ai/settings/claude-code#pr-steward) in **Settings > Code** on claude.ai and select how much PR Steward does on the pull requests that you open. To change the setting, you need a [connected GitHub account](/docs/en/web-quickstart#connect-github).

| Option | What PR Steward does on your pull requests |
| :- | :- |
| **Off** | Starts only when you add the `claude-pr-steward-watching` label or comment `@claude steward` yourself |
| **Only when tagged** | Starts only when you or a teammate with write access adds the `claude-pr-steward-watching` label or comments `@claude steward` |
| **Act on its own** | Starts on each [eligible pull request](/docs/en/pr-steward#when-pr-steward-starts), including in repositories that an Owner or [Claude Ship admin](/docs/en/claude-ship#delegate-claude-ship-administration) [set to **Manual**](/docs/en/pr-steward-setup#choose-when-pr-steward-starts-in-each-repository) |
| **Customize** | Follows each repository's own setting for when to start. You [choose what it works on](#choose-what-pr-steward-works-on) |

Before you choose an option, the settings page shows **Act on its own** as selected. Until you choose one, PR Steward follows each repository's own setting.

PR Steward reads your settings when it starts on a pull request, so a change applies to later starts.

### Choose what PR Steward works on

Use the toggles in your settings to choose what PR Steward works on. A repository's `.claude/skills/steward/SKILL.md` can say something else, so see [which instructions take priority](#which-pr-steward-instructions-take-priority).

1. Go to [**PR Steward**](https://claude.ai/settings/claude-code#pr-steward) in **Settings > Code** on claude.ai
2. For **How much should Steward do on its own?**, select [**Customize**](#turn-off-or-limit-pr-steward-on-all-your-pull-requests)
3. Turn off the toggle for each thing that you don't want PR Steward to do. Each toggle is on until you turn it off:
   * **Failing CI and merge conflicts**
   * **Findings from Code Review and other review bots**
   * **Reviewer comments**
     * **Reply and resolve threads**, which needs **Reviewer comments** on
   * **Include your draft PRs**

With **Customize** selected, the settings look like this:

![PR Steward settings with Customize selected, showing switches for failing CI and merge conflicts, review bot findings, reviewer comments, replies to reviewers, and draft PRs, and a menu for updating from the base branch.](https://mintcdn.com/claude-code/UCPg5ZI_NTwXUI09/images/pr-steward-customize.png?fit=max\&auto=format\&n=UCPg5ZI_NTwXUI09\&q=85\&s=265e30ca53252702649e8a5d6982aabd)

> [!NOTE]
>
> **Customize** also changes when PR Steward starts: it follows each repository's own setting. If you had **Off** or **Only when tagged** selected before, it can then start by itself.

To have PR Steward work on your drafts in repositories that an Owner set to include drafts, leave the **Include your draft PRs** toggle on. PR Steward also works on your drafts in a repository that an Owner set to **Manual**, when someone asks for it on the draft. To keep PR Steward from starting on your drafts in both cases, turn the toggle off.

While the **Failing CI and merge conflicts** toggle is on, you can also say when PR Steward merges the base branch into yours. Set **Update your branch from the base** to **When it falls behind**, **Only on conflicts**, or **Never**.

### Mute PR Steward's comments

To get fewer comments from PR Steward while it keeps working, mute it. PR Steward then skips most comments that only report progress, such as its first comment and its comment after the pull request merges.

A muted PR Steward still replies in review threads, answers questions, and comments when something needs your attention.

You can mute PR Steward on one pull request or on every pull request that you open:

* **One pull request**: post `@claude steward mute` as the only text of a top-level comment. You need write access to the repository. PR Steward adds the `claude-pr-steward-muted` label, which you can also add yourself. To unmute, comment `@claude steward unmute` or remove the label.
* **Every pull request that you open**: go to [**PR Steward**](https://claude.ai/settings/claude-code#pr-steward) in **Settings > Code** on claude.ai and turn on the **Mute Steward's progress comments** switch. If you selected the **Off** option, [select another one](#turn-off-or-limit-pr-steward-on-all-your-pull-requests) to show the switch. PR Steward is muted from the next time it starts on a pull request, and stays muted after you comment `@claude steward unmute`.

### Save PR Steward instructions for every pull request you open

To give PR Steward the same instructions on every pull request that you open, go to [**PR Steward**](https://claude.ai/settings/claude-code#pr-steward) in **Settings > Code** on claude.ai.

If you selected the **Off** option, [select another one](#turn-off-or-limit-pr-steward-on-all-your-pull-requests) to show the **Edit** button. Click **Edit** next to the **Instructions for Steward** setting, enter up to 1,000 characters, and click **Save changes**.

These instructions ask PR Steward to keep commits small and let you answer reviewers:

```text theme={null}
Keep commits small.
Don't reply to reviewers for me.
```

### Save PR Steward instructions for everyone in a repository

To set how PR Steward behaves for everyone in a repository, save a file at `.claude/skills/steward/SKILL.md` and merge it to the default branch.

This example tells PR Steward which work to take on, and how to handle one file and one flaky check:

```markdown theme={null}
---
name: steward
description: House rules for PR Steward in this repository
user-invocable: false
disable-model-invocation: true
---

- Work on failing checks, merge conflicts, and Important findings from Code Review.
- Leave comments from human reviewers to the author.
- Regenerate `package-lock.json` with `npm install`. Don't edit it directly.
- The `e2e-nightly` check is flaky. Re-run it once before you look for a cause.
```

To check that PR Steward follows the file:

1. Open a test pull request after the file reaches the default branch.
2. If the `claude-pr-steward-watching` label doesn't appear by itself, comment `@claude steward`.
3. Once the label is on, have a teammate leave a review comment.

The example leaves comments from human reviewers to the author, so PR Steward should push no fix for that review comment.

PR Steward also reads instructions from files such as `CLAUDE.md`, `.claude/CLAUDE.md`, `.claude/rules/`, and `AGENTS.md` at the repository's root. It reads them from the default branch.

> [!NOTE]
>
> The `/ship` and `/steward` commands in Claude Code read the same file. During a watch, Claude [follows the copy in your checkout](/docs/en/ship-command#save-instructions-for-watches-in-a-repository).

### Which PR Steward instructions take priority

Your settings, the repository's file, and your comments can disagree. PR Steward settles that this way:

* **Whether PR Steward starts**: [the option that you select](#turn-off-or-limit-pr-steward-on-all-your-pull-requests) and [**Include your draft PRs**](#choose-what-pr-steward-works-on) are checked before PR Steward reads any instructions
* **What PR Steward does after it starts**: where your own settings and the repository's [`.claude/skills/steward/SKILL.md`](#save-pr-steward-instructions-for-everyone-in-a-repository) disagree, that file applies. Your comments on the pull request override your own settings there, and a comment that asks PR Steward to stop or hold off also overrides that file
* **Whether PR Steward is [muted](#mute-pr-steward’s-comments)**: if your **Mute Steward's progress comments** switch is on when PR Steward starts, it stays muted after you comment `@claude steward unmute`

## Start or stop PR Steward

Use a comment or a label to start or stop PR Steward on one pull request. To turn it off or limit it on every pull request that you open, [change your settings](#turn-off-or-limit-pr-steward-on-all-your-pull-requests).

### Start or stop PR Steward on one pull request

To stop PR Steward on a pull request, remove the `claude-pr-steward-watching` label, or comment `@claude stop`.

To start or stop PR Steward with a comment, put one of these commands at the start of a top-level comment on an open pull request:

| Comment | What it does |
| :- | :- |
| `@claude stop` | Stops PR Steward. Make the command the whole comment |
| `@claude steward stop` or `@claude unwatch` | Stops PR Steward |
| `@claude steward` | Starts PR Steward |
| `@claude babysit`, `@claude watch`, `@claude babysit stop`, `@claude watch stop` | Other spellings of the start and stop commands |

After you post a stop command, PR Steward removes its labels and confirms in a comment.

PR Steward stays stopped when you push or comment later. To restart it, comment `@claude steward` or add the label again. If it doesn't start, see [PR Steward didn't start on a pull request](/docs/en/pr-steward-troubleshooting#pr-steward-didn’t-start-on-a-pull-request).

### Undo a fix that PR Steward pushed

After you revert a fix, PR Steward can make the same fix again, so take these steps in order:

1. **Hold PR Steward back**: [stop it](#start-or-stop-pr-steward-on-one-pull-request).
2. **Revert the commits**: revert the commits by `Claude <noreply@anthropic.com>` that you want to undo.

### Keep PR Steward off a pull request from the start

Include this marker in the description when you open the pull request:

```html theme={null}
<!-- claude-pr-steward-disable -->
```

To start PR Steward on that pull request later, remove the marker first.

### Who can start and stop PR Steward

To start or stop PR Steward, you need this access to the repository:

| Action | Who can do it |
| :- | :- |
| Start or stop PR Steward with a comment | A person with write access to the repository |
| Start PR Steward by adding the `claude-pr-steward-watching` label | A person with write access |
| Stop PR Steward by removing the label | Any person GitHub allows to remove labels |

## Related resources

* [PR Steward](/docs/en/pr-steward)
* [Troubleshoot PR Steward](/docs/en/pr-steward-troubleshooting)
* [What PR Steward can access](/docs/en/pr-steward-security)
* [Set up PR Steward](/docs/en/pr-steward-setup)