# What PR Steward can access
Source: https://code.claude.com/docs/en/pr-steward-security

Check which GitHub identity, permissions, and repositories PR Steward uses, where its sessions run, and what limits approvals and merges

[PR Steward](/docs/en/pr-steward) is an agent that works on your team's open GitHub pull requests. It acts on GitHub as the [Claude GitHub App](https://github.com/apps/claude) and works on each pull request in a [cloud session](/docs/en/claude-code-on-the-web). On GitHub Enterprise Server, it acts as [the app that your organization created](/docs/en/github-enterprise-server#admin-setup).

The access and limits here are those of a session in an Anthropic-hosted environment. For a self-hosted one, see [Run PR Steward in a self-hosted environment](/docs/en/pr-steward-setup#run-pr-steward-in-a-self-hosted-environment). For how session data is handled, see [Data usage](/docs/en/data-usage).

## PR Steward's identity and permissions

Check what a PR Steward session can reach on GitHub, then how the session itself is set up.

### PR Steward's GitHub access

As its GitHub App, a PR Steward session acts on GitHub with these repositories, permissions, and token:

| Topic | What PR Steward uses |
| :- | :- |
| Repositories | A session starts with the pull request's own repository, which it reads and writes. GitHub search on github.com can return results from other github.com repositories that your organization has added for PR Steward. A session can fetch public repositories on github.com |
| Permissions | Read and write on contents, pull requests, and issues. Your installation of the app can also grant read on checks and statuses and write on Actions. On github.com, your installation can grant write on workflows, which lets PR Steward push changes to workflow files. See the app's [permission list](/docs/en/github-actions#github-app-permissions) |
| Token | The app's token is kept outside the session's sandbox. By default, the session's `gh` and `git` requests go through Anthropic's service, which adds the token |

### PR Steward's session environment

The following table shows where a PR Steward session runs, how it handles permission prompts, and which comments and instruction files it reads:

| Topic | How a session works |
| :- | :- |
| Where the code runs | In a [cloud session](/docs/en/claude-code-on-the-web). See [the environment that PR Steward runs in](/docs/en/pr-steward-setup#choose-the-environment-pr-steward-runs-in) |
| Permission prompts | The session is started in [auto mode](/docs/en/permission-modes#eliminate-prompts-with-auto-mode), and a request for permission is denied |
| Comments | Anthropic's service sends a session the comments and reviews of the pull request's author, people with write access to the repository, and bots. When a session reads the pull request directly, it can also see what anyone else wrote there |
| Instruction files | PR Steward [reads them from the default branch](/docs/en/pr-steward-pull-requests#save-pr-steward-instructions-for-everyone-in-a-repository) |

## Limits on approvals and merges

Steward is designed not to approve or merge pull requests. Use branch protection to require the approvals you want before anything merges.

In an Anthropic-hosted environment, Anthropic's service refuses some requests that a PR Steward session makes as its GitHub App, and leaves others to GitHub's branch rules.

### Requests that Anthropic's service refuses

Anthropic's service refuses these requests from a PR Steward session that acts as its GitHub App:

* Approving a pull request
* Changing branch protection, rulesets, or statuses, or writing check runs
* Deleting a branch
* Pushing tags

### Requests left to GitHub's branch rules

Anthropic's service allows requests such as these. You control them with GitHub's branch rules, on the branches that have rules:

* **Merging, turning on auto-merge, and force-pushing**: before GitHub's branch rules apply, two checks run on the commands that Claude runs
* **Pushing to a branch other than the pull request's**: a session can push to any branch in that repository that GitHub lets the Claude GitHub App push to
* **Dismissing a review**: to limit who can do it, use GitHub's branch rules, for example **Restrict who can dismiss pull request reviews** in a classic branch protection rule

Two checks run on a command that merges, turns on auto-merge, or force-pushes. Permission rules deny the usual commands for these actions. [Auto mode's check](/docs/en/permission-modes#how-auto-mode-evaluates-actions) judges commands that no rule matches. The rules match a command's text and the check is a model's judgment, so a command that's written another way can pass both.

To have GitHub enforce reviews on what PR Steward pushes, [require reviews with branch rules](/docs/en/pr-steward-setup#require-reviews-with-branch-rules) and keep the Claude GitHub App off each ruleset's bypass list. In a classic branch protection rule, keep it off the **Allow specified actors to bypass required pull requests** list.

## Related resources

* [Set up PR Steward](/docs/en/pr-steward-setup)
* [PR Steward](/docs/en/pr-steward)
* [Data usage](/docs/en/data-usage)