# Set up PR Steward
Source: https://code.claude.com/docs/en/pr-steward-setup

Turn on PR Steward for your Claude organization: require reviews, add a repository, set spend limits, and choose when it starts and for which authors

To set up [PR Steward](/docs/en/pr-steward), turn it on for your Claude organization and then for each repository. You need an [Owner role](/docs/en/server-managed-settings#access-control) or the [Claude Ship Admin permission](/docs/en/claude-ship#delegate-claude-ship-administration).

Once it's on in a repository, PR Steward pushes commits to pull requests there to address review feedback, and attempts to fix failing checks and resolve merge conflicts. It starts by itself or when someone asks for it, [as you choose for each repository](#choose-when-pr-steward-starts-in-each-repository).

## Prerequisites

Check that your organization [qualifies for PR Steward](/docs/en/pr-steward#availability).

In your Claude organization, which you manage at [claude.ai](https://claude.ai/admin-settings), you need:

* An [Owner role](/docs/en/server-managed-settings#access-control) or the [Claude Ship Admin permission](/docs/en/claude-ship#delegate-claude-ship-administration)
* [Usage credits](https://support.claude.com/en/articles/12429409-extra-usage-for-paid-claude-plans), which pay for PR Steward's work
* The GitHub connector, turned on at [**Organization settings > Connectors**](https://claude.ai/admin-settings/connectors). With it on, people in your organization can [connect their GitHub accounts](/docs/en/web-quickstart#connect-github) to Claude

If you have only the Claude Ship Admin permission, ask an Owner to add usage credits and turn on the GitHub connector before you start. During setup, ask that Owner to set the [monthly spend limit](#set-pr-steward’s-spend-limits) and to choose a [build environment](#set-up-pr-steward’s-build-environment) if PR Steward needs one.

On GitHub, you need this access, or someone who has it:

* Owner of the GitHub organization, to install the [Claude GitHub App](https://github.com/apps/claude) and [link it to your Claude organization](/docs/en/admin-setup#connected-github-accounts)
* Admin of the repository, to add branch rules. A private repository also needs a [paid GitHub plan](https://docs.github.com/en/get-started/learning-about-github/githubs-plans)
* Push access to each repository that you add, from the GitHub account that you connect to Claude

## Require reviews with branch rules

Add these rules in GitHub before you turn on PR Steward.

**1. Require an approval**

Add a ruleset rule on the default branch that requires a pull request with at least one approval.

**2. Require a new approval after a push**

In that rule, dismiss stale approvals when new commits are pushed, or require approval of the most recent push.

**3. Check the ruleset's bypass list**

Keep the Claude GitHub App off the ruleset's bypass list. On GitHub Enterprise Server, that's [the app that your organization created](/docs/en/github-enterprise-server#admin-setup). If PR Steward runs in a [self-hosted environment](#run-pr-steward-in-a-self-hosted-environment), keep the runner's git identity off it.

**4. Protect other branches**

Add rules to any other branch that you want to protect from PR Steward's pushes. Block force pushes on the branches whose history you want to keep.

> [!NOTE]
>
> These reviews can count as the approval in step 1:
>
> * Claude's review, under a [Claude Approvals policy that lets Claude approve](/docs/en/approvals-github-rules#merges-without-human-review)
> * An approval from a session in a [self-hosted environment](#run-pr-steward-in-a-self-hosted-environment)

## Turn on PR Steward and add repositories

Start on [**Organization settings > Claude Ship**](https://claude.ai/admin-settings/claude-ship).

The **Repositories** table on that page lists each repository with its **Steward** setting:

![The Repositories table on the Claude Ship page, with an Add button and three repositories whose Steward setting is Manual, Off, and On. Each row has an Edit button.](https://mintcdn.com/claude-code/m8g1GCAfXOC2S2lu/images/pr-steward-setup-repositories.png?fit=max\&auto=format\&n=m8g1GCAfXOC2S2lu\&q=85\&s=260950e9b8090a8295c678097002de9c)

> [!WARNING]
>
> Adding a repository can start [Code Review](/docs/en/code-review-setup) there, which is billed.
>
> * **No repository is listed yet**: a dialog asks what Claude does on the repositories that you add, and **Code review** is selected by default. If you select **Steward** in the dialog, PR Steward turns on for the organization and those repositories before you've set a spend limit.
> * **Others are already listed**: no dialog opens, and the new one is set up for review at every push by default.
>
> To change that, [set when reviews run](/docs/en/code-review-setup#set-when-reviews-run) or [turn off Code Review](/docs/en/code-review-setup#turn-off-code-review-or-remove-a-repository) for the repository.

**1. Add a repository**

If the repository is already listed under **Repositories**, skip this step. Otherwise, click **Add**, connect your GitHub account if asked, and select the repository. If a dialog then asks what Claude does on it, click **Not now**, which keeps the repository listed.

**2. Set which authors PR Steward works for**

Under the **Steward** switch, use **Runs for** to set whose pull requests PR Steward works on. Select **All eligible authors**, or select **Listed users only** to pilot with a few people, and enter their GitHub usernames.

If your repositories are on a GitHub Enterprise Server instance, enter the username that each person has on that instance. If a person also opens pull requests in your github.com repositories, enter both of their usernames.

**3. Turn on PR Steward for the organization**

Click the **Steward** switch, then click **Turn on**.

**4. Set PR Steward's monthly limit**

If you have only the Claude Ship Admin permission, ask an Owner to complete this step before you continue.

Go to [**Organization settings > Usage**](https://claude.ai/admin-settings/usage). Under **Services**, set the limit in the **PR Steward** row. PR Steward has no spend limit of its own until you set one.

**5. Turn on PR Steward for the repository**

On the **Claude Ship** page, click **Edit** beside the repository. Set **Steward** to [**Manual (@claude steward)**](#choose-when-pr-steward-starts-in-each-repository). Click **Change** beside **Steward spend cap** and enter the cap, in US dollars. See [how the cap works](#set-pr-steward’s-spend-limits).

**6. Test PR Steward**

Open a pull request from an account that has write access and that **Runs for** covers. Comment `@claude steward`. The `claude-pr-steward-watching` label appears. Unless you [muted PR Steward](/docs/en/pr-steward-pull-requests#mute-pr-steward’s-comments), a comment headed **Claude PR Steward** appears too.

If the label doesn't appear, see [Troubleshoot PR Steward](/docs/en/pr-steward-troubleshooting).

## Roll out PR Steward to more pull requests

When PR Steward's fixes match what your reviewers would do, set the repository to **On**. For each repository that you add later, [require reviews](#require-reviews-with-branch-rules) there first. Then repeat these steps from [Turn on PR Steward and add repositories](#turn-on-pr-steward-and-add-repositories): add the repository, turn on PR Steward for it, and test PR Steward. You can turn on PR Steward in up to 256 repositories.

### Choose when PR Steward starts in each repository

On the **Claude Ship** page, click **Edit** beside a repository and open the **Steward** menu:

![The Steward menu in a repository's Edit dialog, listing Off, On, On (including drafts), and Manual (@claude steward), which is selected.](https://mintcdn.com/claude-code/m8g1GCAfXOC2S2lu/images/pr-steward-setup-edit-options-light.png?fit=max\&auto=format\&n=m8g1GCAfXOC2S2lu\&q=85\&s=2566eeee961b793ea64817c39f600b35)

Select when you want PR Steward to start:

| Option | When PR Steward starts |
| :- | :- |
| **Manual (@claude steward)** | When a person with write access comments `@claude steward` or adds the `claude-pr-steward-watching` label |
| **On** | When an [eligible pull request](/docs/en/pr-steward#when-pr-steward-starts) is opened, reopened, or marked ready for review. Also at the next push to an open one that it hasn't started on before. On a listed bot's pull request, only [after a check fails](#when-pr-steward-starts-on-pull-requests-from-bots) or when someone asks |
| **On (including drafts)** | The same as **On**, and on draft pull requests |
| **Off** | PR Steward doesn't start in the repository |

In a **Manual** repository, a comment or the label can start PR Steward on [a draft](/docs/en/pr-steward-pull-requests#choose-what-pr-steward-works-on). It doesn't start PR Steward on the other pull requests that [PR Steward skips](/docs/en/pr-steward#when-pr-steward-starts).

If a developer selects [**Act on its own**](/docs/en/pr-steward-pull-requests#turn-off-or-limit-pr-steward-on-all-your-pull-requests), PR Steward also starts on their pull requests in a **Manual** repository.

### Limit which authors PR Steward works for

To skip an author, add their GitHub username to **Excluded users**, under the **Steward** switch.

If someone listed under **Excluded users** or **Runs for** changes their GitHub username, add the new username to the same list. Until you do, PR Steward can start on an excluded person's pull requests, and doesn't start on a listed person's.

## Run PR Steward on pull requests from bots

PR Steward can work on pull requests that another service's bot opens, such as dependency updates from `renovate[bot]` or `dependabot[bot]`. When a check fails on one of those pull requests, PR Steward can start by itself and attempt a fix. The repository has to be on github.com and list the bot in its `.claude/skills/steward/SKILL.md` file.

Before you list a bot, [add branch rules](#require-reviews-with-branch-rules), then [turn on PR Steward and add the repository](#turn-on-pr-steward-and-add-repositories).

### Decide which bots to trust and limit what PR Steward can reach

List a bot only if you trust its pull requests as much as those of a teammate with write access. For example, omit a bot whose pull requests carry outside contributors' commits, such as a mirror or import bot.

To reproduce a failing check, PR Steward checks out the pull request's branch and can run the repository's installs, builds, and tests. The updated dependency's code then runs [where PR Steward runs](/docs/en/pr-steward-security#pr-steward’s-session-environment). A failed check from a dependency scanner or another tool that blocks packages can start PR Steward too, so PR Steward might install a version that your CI refused.

Before you list a bot, check [when a fix can merge before a person reads it](#pull-requests-from-bots-with-auto-merge-on), and what a [PR Steward session](/docs/en/pr-steward-security) can reach:

* **Branches**: a session can push to [any branch in the repository that GitHub lets the Claude GitHub App push to](/docs/en/pr-steward-security#requests-left-to-github’s-branch-rules). [Add branch rules](#require-reviews-with-branch-rules) to the default branch and your release branches. Keep the app off their bypass lists, along with the git identity of any [self-hosted environment's runner](#run-pr-steward-in-a-self-hosted-environment)
* **Workflow files**: check whether your installation of the app [grants write on workflows](/docs/en/pr-steward-security#pr-steward’s-github-access), which lets PR Steward push changes to them. With that permission, a session can push a workflow file to a new branch, and GitHub Actions can run it there with your Actions secrets. Branch rules on the default branch and release branches don't apply to that branch
* **Environment and credentials**: limit PR Steward's [environment](#choose-the-environment-pr-steward-runs-in) and [credentials](#give-pr-steward-credentials-from-a-claude-tag-bundle) to what it needs to build and test your code. An environment's [setup script](/docs/en/cloud-environments#setup-scripts) can run on the pull request's branch before Claude Code launches. If it installs the repository's dependencies, the updated dependency's code can run before PR Steward starts work

### Check the GitHub Actions workflows that PR Steward triggers

PR Steward's pushes and the [labels](/docs/en/pr-steward-pull-requests#what-pr-steward-adds-to-a-pull-request) that it adds and removes can trigger your GitHub Actions workflows. Those workflows can then run the updated dependency.

Before you list Dependabot, check your Actions secrets and `GITHUB_TOKEN` permissions, because a workflow gets different access when PR Steward triggers it than when Dependabot does:

* **Dependabot triggers the run, or someone re-runs that run**: for most events, GitHub gives it a `GITHUB_TOKEN` that's read-only by default, and [Dependabot secrets in place of Actions secrets](https://docs.github.com/en/code-security/reference/supply-chain-security/troubleshoot-dependabot/dependabot-on-actions)
* **PR Steward's push or one of its labels triggers the run**: the run gets the same `GITHUB_TOKEN` permissions and Actions secrets as a run that a teammate triggers

If you skip a job for any listed bot with a condition on `github.actor`, such as `github.actor != 'dependabot[bot]'`, that job can run when PR Steward triggers the workflow. Check what that job can reach.

### Turn on PR Steward for a bot

A repository can list up to 20 bots, which are other services' accounts whose logins end in `[bot]`. Omit `claude[bot]`, because PR Steward rejects the whole list if it includes that account. Steps 2 and 3 require the [Owner](/docs/en/server-managed-settings#access-control) role or the [Claude Ship Admin permission](/docs/en/claude-ship#delegate-claude-ship-administration).

To turn on PR Steward for a bot, list the bot, check your organization's settings, and test the result:

**1. List the bot in .claude/skills/steward/SKILL.md**

On the default branch, create `.claude/skills/steward/SKILL.md` if the repository has none, and add a `steward:` block to its front matter.

This example lists `renovate[bot]` and sets a [spending limit](#spending-limit-for-pull-requests-from-bots):

```markdown theme={null}
---
name: steward
description: House rules for PR Steward in this repository
user-invocable: false
disable-model-invocation: true
steward:
  bot_authors: ["bot:renovate"]
  max_usd_per_pr: 10
---
```

The front matter has to start on the file's first line. Write each bot as `bot:` and its login without `[bot]`. If the file [already has front matter](/docs/en/pr-steward-pull-requests#save-pr-steward-instructions-for-everyone-in-a-repository), add only the `steward:` block.

**2. Set Steward to On for the repository**

Go to [**Organization settings > Claude Ship**](https://claude.ai/admin-settings/claude-ship) and click **Edit** beside the repository. To let PR Steward start on the bot's pull requests, by itself or when someone asks, set **Steward** to **On** or **On (including drafts)**. With either option, PR Steward also starts by itself on people's [eligible pull requests](/docs/en/pr-steward#when-pr-steward-starts).

**3. Check which authors PR Steward works for**

Close the **Edit** dialog. On the **Claude Ship** page, under the **Steward** switch, look at the **Runs for** setting. If it's **Listed users only**, add the bot's login, such as `renovate[bot]`, to the listed users.

**4. Test PR Steward on one of the bot's pull requests**

If the repository had no `steward:` block until now, wait up to an hour after it reaches the default branch. Then, from an account with write access, comment `@claude steward` on an open pull request from the bot that isn't a draft and has auto-merge off. The `claude-pr-steward-watching` label and a comment headed **Claude PR Steward** appear.

If the `claude-pr-steward-watching` label doesn't appear, see [PR Steward didn't start on a pull request from a bot](/docs/en/pr-steward-troubleshooting#pr-steward-didn’t-start-on-a-pull-request-from-a-bot).

### When PR Steward starts on pull requests from bots

On a listed bot's pull request, PR Steward starts by itself once a check fails or times out on the latest commit. The check has to fail or time out within 24 hours after the pull request is opened, reopened, marked ready for review, or pushed to.

PR Steward doesn't start by itself on some pull requests from a listed bot, for example:

* **A pull request that was already open when you turned on PR Steward for the bot**: PR Steward can start after the bot's next push. To start it sooner, comment `@claude steward`
* **A draft**: unless **Steward** is set to **On (including drafts)**, mark it ready for review. If its checks have already failed, also comment `@claude steward`
* **A pull request from `github-actions[bot]`**: comment `@claude steward`
* **A pull request with auto-merge on**: see [Pull requests from bots with auto-merge on](#pull-requests-from-bots-with-auto-merge-on)

For other causes, see [PR Steward didn't start on a pull request from a bot](/docs/en/pr-steward-troubleshooting#pr-steward-didn’t-start-on-a-pull-request-from-a-bot).

### Spending limit for pull requests from bots

Each pull request from a listed bot has its own spending limit, which covers all of PR Steward's sessions on it. The limit is \$10 unless you set the `max_usd_per_pr` key, which takes a number from 5 to 50. A change to the key can take up to five minutes to apply, and reaches a pull request the next time PR Steward starts on it.

At the limit, PR Steward stops on that pull request and says so in a comment. Spend can pass the limit before it stops. A person with write access can start it again, with the full limit.

These costs and limits apply as well:

* **The repository's spend cap and your organization's limits**: see [Set PR Steward's spend limits](#set-pr-steward’s-spend-limits). Each session starts with the spend cap or what's left of the pull request's limit, whichever is lower
* **Code Review**: where [reviews run after every push](/docs/en/code-review-setup#set-when-reviews-run), a push from PR Steward can start a review, which has [its own cost](/docs/en/code-review-costs)

### Pull requests from bots with auto-merge on

PR Steward doesn't start by itself on a listed bot's pull request that has GitHub's auto-merge on, because GitHub could merge the fix before anyone reads it. A person with write access can start it there with `@claude steward`.

To let PR Steward start by itself when auto-merge is on, add `allow_auto_merge: true` under `steward:` in `.claude/skills/steward/SKILL.md` on the default branch. If PR Steward skipped a pull request before you added the key, have the bot push to it again.

> [!WARNING]
>
> A fix from PR Steward can merge before any person reads it, for example:
>
> * You set `allow_auto_merge: true`
> * A person starts PR Steward on a pull request that has auto-merge on
> * Auto-merge is turned on after PR Steward starts
> * The bot merges its own pull requests
>
> Your [branch rules](#require-reviews-with-branch-rules) decide whether the fix needs a review first.

### Stop PR Steward on pull requests from bots

To stop PR Steward from starting on a bot's pull requests, remove the bot from the `bot_authors` list in `.claude/skills/steward/SKILL.md` on the default branch. The change can take up to five minutes to apply.

PR Steward keeps working on pull requests that already have the `claude-pr-steward-watching` label. To stop it on one of those pull requests, remove the label or [comment `@claude stop`](/docs/en/pr-steward-pull-requests#start-or-stop-pr-steward-on-one-pull-request).

## Control what PR Steward spends

Billing [continues while usage credits are turned off](/docs/en/claude-ship#how-each-claude-ship-agent-is-billed).

### See what PR Steward spent

To see a repository's estimated spend on PR Steward, open its **Edit** dialog. For your organization's estimated total over the last 30 days, go to [claude.ai/analytics/pr-steward](https://claude.ai/analytics/pr-steward).

### Set PR Steward's spend limits

Change the monthly limit in [**Organization settings > Usage**](https://claude.ai/admin-settings/usage), under **Services**, in the **PR Steward** row. The row appears after you first turn on PR Steward. Change a repository's spend cap or its [monthly spend limit](/docs/en/code-review-costs#set-a-monthly-spend-limit-for-a-repository) in the repository's **Edit** dialog. When PR Steward reaches a limit, look for its comment on the pull request:

* **Its monthly limit, or your organization's usage-credit limit**: PR Steward pauses. It picks up again at the next push or comment once usage credits can pay again
* **A repository's monthly spend limit**: PR Steward pauses on each pull request after a quiet period there. Until then it keeps working, including on new pushes and comments. In a [self-hosted environment](#run-pr-steward-in-a-self-hosted-environment), PR Steward stops instead, and a person with write access has to start it again. In both cases, spend can pass the limit first
* **The spend cap**: PR Steward stops on that pull request. Spend can pass the cap before it stops. A person with write access can start it again, with the full cap. When PR Steward works on a pull request for more than about a week, it can start a new [cloud session](/docs/en/claude-code-on-the-web), and the full cap then applies again
* **The limit for a bot's pull request**: see [Spending limit for pull requests from bots](#spending-limit-for-pull-requests-from-bots)

At a repository's monthly spend limit, PR Steward doesn't start on more pull requests there. After you raise the limit or the month's spend resets, a paused PR Steward picks up again at the next push or comment. Work that [promotional credits](/docs/en/claude-ship#how-each-claude-ship-agent-is-billed) cover continues past that limit.

With no usage credits left to spend, PR Steward doesn't start, and the **Claude Ship** page shows **Steward cannot start on pull requests**. Add usage credits or raise the limit on the **Usage** page.

## Skip Code Review on PR Steward's pushes

To pay for fewer reviews, you can have [Code Review](/docs/en/code-review) skip PR Steward's pushes with the **Skip reviews of Steward's own pushes** switch. By default, each of those pushes can start a [billed review](/docs/en/code-review-costs#how-often-reviews-run).

> [!WARNING]
>
> If you skip these reviews, PR Steward's commits can merge unreviewed, because a required **Claude Code Review** check still passes. Before you skip them, [require an approval after each push with branch rules](#require-reviews-with-branch-rules). If you use [Claude Approvals](/docs/en/approvals), also check [whether your policy allows merges without human review](/docs/en/approvals-github-rules#merges-without-human-review).

With Code Review and PR Steward both on, go to [**Organization settings > Claude Ship**](https://claude.ai/admin-settings/claude-ship) and turn on the **Skip reviews of Steward's own pushes** switch in either place:

* **For the organization**: find it under the **Steward** switch.
* **For one repository**: click **Edit** beside the repository. Your choice for the repository overrides the organization's setting.

When Code Review skips one of PR Steward's pushes, the check run's title is **Code review skipped: PR Steward's own push**. To review the skipped commits, comment [`@claude review`](/docs/en/code-review-pull-requests#comment-commands).

### Reviews that can still run after PR Steward pushes

With the **Skip reviews of Steward's own pushes** switch on, a push from PR Steward can still start a billed review, for example:

* **A review is in progress**: PR Steward pushes while a review of the pull request is queued or running
* **Someone else's commit is unreviewed**: PR Steward pushes on top of a commit that someone else pushed and that Code Review hasn't finished reviewing

### Claude Approvals after Code Review skips PR Steward's push

If a condition in your Claude Approvals policy uses Code Review's result, Approvals can respond to a skipped review in several ways, for example:

* Count an earlier review's result, such as one that your policy's [`reuse`](/docs/en/approvals-policy#reuse) key keeps. The **Claude Approvals** check can then pass on commits that Code Review skipped.
* Start a billed review itself.
* Fail the **Claude Approvals** check. To give the policy a new result, comment `@claude review`.

## Set up PR Steward's build environment

Choose an environment for PR Steward when it needs more to build and test your code.

### Choose the environment PR Steward runs in

To add a setup script, environment variables, or different network access, use an [organization-shared environment](/docs/en/cloud-environments#organization-shared-environments). On the **Claude Ship** page, select a **Default environment** under **Where it runs**. To override it for one repository, click **Change** beside **Environment** in the **Edit** dialog.

With neither set, PR Steward can use your organization's [default environment](/docs/en/cloud-environments#the-default-environment). If that default is [self-hosted](#run-pr-steward-in-a-self-hosted-environment), select it or another environment for PR Steward under **Where it runs**. Until you do, pull requests can get a [comment that PR Steward hasn't started](/docs/en/pr-steward-troubleshooting#pr-steward-posted-a-comment-that-says-why). If your organization has no default, PR Steward runs in an Anthropic-hosted environment with no setup script and no environment variables.

### Run PR Steward in a self-hosted environment

For the environment that PR Steward runs in, you can select a [self-hosted environment](/docs/en/self-hosted-environments). Its runners need Claude Code v2.1.317 or later.

> [!NOTE]
>
> From [February 16, 2027](/docs/en/auto-mode-classifier-billing#when-the-fallback-ends), your runners need Claude Code v2.1.345 or later to run PR Steward. Before that date, follow the steps in [Update runners for auto mode](/docs/en/self-hosted-environments-deploy#update-runners-for-auto-mode). To stay at or above PR Steward's minimum version, [upgrade your runners](/docs/en/self-hosted-environments-deploy#pin-the-version) as new Claude Code releases come out.
>
> If your runners set [`CLAUDE_CODE_AUTO_MODE_SERVER`](/docs/en/env-vars) to `0`, make sure that any proxy or gateway [passes auto mode's server review through](/docs/en/auto-mode-classifier-billing#make-the-session-eligible), then remove the variable. It's a temporary setting.

The [limits on approvals and merges](/docs/en/pr-steward-security#limits-on-approvals-and-merges) are described for Anthropic-hosted sessions only. On a runner without [Anthropic-managed git](/docs/en/self-hosted-environments-deploy#use-the-anthropic-git-proxy), PR Steward pushes with the runner's own git credentials.

> [!WARNING]
>
> In a self-hosted environment, Claude can reach GitHub directly with [any GitHub credential that a session can read](/docs/en/self-hosted-environments-deploy#harden-your-deployment). Anthropic's service can't refuse an approval that's made that way. GitHub can count it toward the approvals that you require.

In a self-hosted environment, PR Steward doesn't load a `CLAUDE.md` or rules file from the runner or from the runner's checkout of the pull request. It doesn't load a [managed `CLAUDE.md`](/docs/en/memory#deploy-organization-wide-claude-md). Put what PR Steward should follow [on the repository's default branch](/docs/en/pr-steward-pull-requests#save-pr-steward-instructions-for-everyone-in-a-repository).

### Give PR Steward credentials from a Claude Tag bundle

To give PR Steward a credential, such as a login for a private package registry, keep it in a [Claude Tag bundle](https://claude.com/docs/claude-tag/concepts/glossary#bundle) and turn on the bundle for PR Steward. In a [self-hosted environment](#run-pr-steward-in-a-self-hosted-environment), PR Steward can use a bundle only through a [self-hosted Agent Proxy](/docs/en/self-hosted-agent-proxy). For PR Steward's pushes behind the Agent Proxy, see [Git and GitHub limits behind a self-hosted Agent Proxy](/docs/en/self-hosted-agent-proxy-deploy#git-and-github-limits-behind-a-self-hosted-agent-proxy).

To put a credential in a bundle, [set up Claude Tag](https://claude.com/docs/claude-tag/admins/setup-overview) and [create a bundle](https://claude.com/docs/claude-tag/admins/add-connections#create-a-bundle).

> [!WARNING]
>
> PR Steward works unattended and [reads pull request text that other people write](/docs/en/pr-steward-security#pr-steward’s-session-environment), which could steer how it uses a credential. [Limit each credential](https://claude.com/docs/claude-tag/admins/add-connections#limit-access-to-specific-resources) to the hosts and permissions that building and testing your code needs.

When you turn on a bundle for PR Steward, the switch covers every credential in it, for every pull request that PR Steward works on in your organization.

To turn on the bundle for PR Steward:

1. Go to [**Organization settings > Claude Tag**](https://claude.ai/admin-settings/claude-tag), select the **Bundles** tab, and open the bundle.
2. Under **Where it applies**, turn on the switch in the **PR Steward** row and click **Save changes**.

An install or a test in a PR Steward session can fail with a 403 that starts with this text:

```text wrap theme={null}
denied by policy: this host's bundle of logins and rules isn't turned on for PR Steward
```

If PR Steward needs that host to build or test your code, turn on the **PR Steward** switch for the bundle that holds the host's credential. That can be a bundle with **Everywhere** turned on, because the two switches are separate. If the bundle holds more than PR Steward needs, [create a bundle](https://claude.com/docs/claude-tag/admins/add-connections#create-a-bundle) with that credential alone, and turn on PR Steward for that one.

## Turn off PR Steward

You can turn off PR Steward to stop it from starting on more pull requests. After you do, it keeps working for a time on pull requests that already have the `claude-pr-steward-watching` label. If you turn it off for one author, that time can be about a week.

To stop PR Steward there as well, first remove the label from the pull requests that the change covers.

Then turn off PR Steward on the **Claude Ship** page:

| To turn off PR Steward for | Then |
| :- | :- |
| The organization | Click the **Steward** switch |
| One repository | Click **Edit** beside the repository and set **Steward** to **Off** |
| One author | Add their GitHub username to **Excluded users** |

If you turned it off first, remove the labels afterward to stop PR Steward, unless your GitHub organization is linked to more than one Claude organization.

## Next steps

* [Work with PR Steward](/docs/en/pr-steward-pull-requests)
* [What PR Steward can access](/docs/en/pr-steward-security)