# Troubleshoot PR Steward
Source: https://code.claude.com/docs/en/pr-steward-troubleshooting

Fix a PR Steward that didn't start, stopped, or paused on a GitHub pull request, and resolve the messages that you see while setting it up

When [PR Steward](/docs/en/pr-steward) doesn't do what you expect on a pull request, look for a comment from it first. If PR Steward posted one, [match the comment](#pr-steward-posted-a-comment-that-says-why). If it left nothing on the pull request, check [why it didn't start](#pr-steward-didn’t-start-on-a-pull-request).

## PR Steward didn't start on a pull request

Some causes leave nothing on the pull request, so check each of these sections.

### PR Steward didn't respond to your comment

If you commented `@claude steward` on github.com and PR Steward didn't start, look at your comment:

| What you see | What to check |
| :- | :- |
| No 👀 reaction | That it's a new comment and not an edit, and that you have write access |
| A 👀 reaction, and no `claude-pr-steward-watching` label after it | That the command is at the start of a top-level comment. Then check the other sections under [PR Steward didn't start on a pull request](#pr-steward-didn’t-start-on-a-pull-request) |

### Pull requests that PR Steward doesn't start on

Check whether your pull request is one that PR Steward skips:

| Cause | What to do |
| :- | :- |
| The pull request is a draft | Mark it ready for review. For work on drafts, see [**Include your draft PRs**](/docs/en/pr-steward-pull-requests#choose-what-pr-steward-works-on) |
| A bot opened the pull request | See [PR Steward didn't start on a pull request from a bot](#pr-steward-didn’t-start-on-a-pull-request-from-a-bot) |
| The pull request comes from a fork, or its author lacks write access to the repository | Fix failing checks and answer review comments yourself |
| The description contains `<!-- claude-pr-steward-disable -->` | Remove the marker from the description, then comment `@claude steward` |
| Another Claude session in your Claude organization is already watching the pull request, for example a cloud session with [auto-fix](/docs/en/claude-code-on-the-web#auto-fix-pull-requests) on | Turn off auto-fix in that session, then comment `@claude steward` again |

### A setting keeps PR Steward off

A setting can keep PR Steward from starting:

| Cause | What to do |
| :- | :- |
| The repository is [set to **Manual**](/docs/en/pr-steward-setup#choose-when-pr-steward-starts-in-each-repository), or [your own option](/docs/en/pr-steward-pull-requests#turn-off-or-limit-pr-steward-on-all-your-pull-requests) is **Off** or **Only when tagged** | On a person's pull request, comment `@claude steward` |
| The pull request is a teammate's, and their own option is **Off** | Ask them to comment `@claude steward` |
| PR Steward is off for the repository or for the author's GitHub account | Ask an [Owner](/docs/en/server-managed-settings#access-control) or [Claude Ship admin](/docs/en/claude-ship#delegate-claude-ship-administration) of your Claude organization to [add the repository](/docs/en/pr-steward-setup#turn-on-pr-steward-and-add-repositories) or to change [which authors PR Steward works for](/docs/en/pr-steward-setup#limit-which-authors-pr-steward-works-for) |

To confirm the last cause, have the author open their [PR Steward settings page](https://claude.ai/settings/claude-code#pr-steward). It shows a banner when your organization has turned off PR Steward. It also shows one when the GitHub account that they connected there is excluded.

### PR Steward didn't start on a pull request from a bot

On github.com, PR Steward works on pull requests from another service's bot only if the `steward:` block in the repository's `.claude/skills/steward/SKILL.md` file [lists the bot](/docs/en/pr-steward-setup#run-pr-steward-on-pull-requests-from-bots). On GitHub Enterprise Server, or if `claude[bot]` opened the pull request, fix failing checks yourself. If PR Steward left a comment, [look up that comment](#comments-pr-steward-posts-on-a-pull-request-from-a-bot).

If the bot is listed, check PR Steward's settings for these causes:

| Cause | What to do |
| :- | :- |
| The repository's **Steward** setting is **Manual** | Ask an [Owner](/docs/en/server-managed-settings#access-control) to [set it to **On**](/docs/en/pr-steward-setup#turn-on-pr-steward-for-a-bot), which also starts PR Steward on people's eligible pull requests. Then comment `@claude steward` from an account with write access |
| The **Runs for** setting is **Listed users only**, and the listed users don't include the bot's login | Ask an Owner to [add the login](/docs/en/pr-steward-setup#turn-on-pr-steward-for-a-bot), then comment `@claude steward` |
| The **Excluded users** list includes the bot's login | Ask an Owner to remove the bot's login from [**Excluded users**](/docs/en/pr-steward-setup#limit-which-authors-pr-steward-works-for), then comment `@claude steward` |
| The `steward:` block was added less than an hour ago to a repository that had none | Wait up to an hour, then comment `@claude steward` |
| PR Steward can't read the `steward:` block | [Fix the block](#comments-pr-steward-posts-on-a-pull-request-from-a-bot). PR Steward's comment about it may be on another pull request from a bot |

If PR Steward didn't start by itself, also look at the pull request and its checks for these causes:

| Cause | What to do |
| :- | :- |
| The pull request was already open when you listed the bot or set the repository to **On**, and hasn't been pushed to, reopened, or marked ready for review since | Comment `@claude steward`, or have the bot push again so that the checks run again |
| No check failed in the [24 hours](/docs/en/pr-steward-setup#when-pr-steward-starts-on-pull-requests-from-bots) after the pull request was last opened, reopened, marked ready for review, or pushed to | Comment `@claude steward` |
| In a public repository, someone without write access may have started the failed check's run, or PR Steward couldn't read where the run came from. For example, the workflow runs on the `pull_request_target` or `workflow_run` event, or `github-actions[bot]` started the run | Comment `@claude steward` |
| The pull request has auto-merge on | See [Pull requests from bots with auto-merge on](/docs/en/pr-steward-setup#pull-requests-from-bots-with-auto-merge-on) |

### Many pull requests opened in a short time

If PR Steward started on many pull requests in your organization in a short time, comment `@claude steward`. If the `claude-pr-steward-watching` label still doesn't appear, comment again later.

## PR Steward posted a comment that says why

The following tables list comments PR Steward posts when it can't start, stops, or pauses, and what to do about each.

### Comments when PR Steward can't start

This table gives the next step for comments PR Steward posts when it doesn't start:

| Comment says | What to do |
| :- | :- |
| `PR Steward didn't start: only someone with write access` | Have a person with write access add the `claude-pr-steward-watching` label or comment `@claude steward` |
| `PR Steward hasn't started: your organization has no extra usage available` | Ask an Owner to add usage credits or raise the spend limit in [**Organization settings > Usage**](https://claude.ai/admin-settings/usage). If you asked PR Steward to start, it then starts when you ask again. Otherwise, it starts at the next push. On a bot's pull request, comment `@claude steward` instead |
| `PR Steward hasn't started: this repository has reached its monthly spend limit` | Ask an Owner to raise the [repository's monthly spend limit](/docs/en/code-review-costs#set-a-monthly-spend-limit-for-a-repository), or wait for the first of the month (UTC). Then comment `@claude steward` |
| `PR Steward hasn't started: billing for PR Steward isn't set up` | Ask an Owner or Claude Ship admin to pick a repository where PR Steward is on and [change its **Steward** setting](/docs/en/pr-steward-setup#choose-when-pr-steward-starts-in-each-repository) to another option than **Off**. They can change it back straight away |
| `PR Steward hasn't started: your Claude organization hasn't picked where it runs yet` | Ask an Owner to [select an environment for PR Steward](/docs/en/pr-steward-setup#choose-the-environment-pr-steward-runs-in), then comment `@claude steward` |
| `PR Steward hasn't started: it can't use the environment that your Claude organization picked for it` | Ask an Owner to [select another environment for PR Steward](/docs/en/pr-steward-setup#choose-the-environment-pr-steward-runs-in), then comment `@claude steward` |
| `PR Steward hasn't started: the self-hosted runners it would run on need Claude Code 2.1.317 or newer` | Ask whoever runs your [self-hosted environment](/docs/en/pr-steward-setup#run-pr-steward-in-a-self-hosted-environment) to [update its runners](/docs/en/self-hosted-environments-deploy#pin-the-version), then comment `@claude steward` |
| `Claude PR Steward couldn't start, so it isn't watching this pull request` | Add the label or comment `@claude steward` to try again |
| `Claude PR Steward couldn't start on this pull request because the setup script` | Ask someone who can edit the [environment that PR Steward runs in](/docs/en/pr-steward-setup#choose-the-environment-pr-steward-runs-in) to fix its setup script, then start PR Steward again |
| `this repository has PR Steward enabled in more than one Claude workspace` | Ask the Owners or Claude Ship admins to keep the repository in one Claude organization and remove it from the others |

### Comments PR Steward posts on a pull request from a bot

PR Steward posts these comments on pull requests that another service's bot opened:

| Comment says | What to do |
| :- | :- |
| `PR Steward didn't start: a bot opened this pull request` | [List the bot](/docs/en/pr-steward-setup#turn-on-pr-steward-for-a-bot) on the default branch, and ask an [Owner](/docs/en/server-managed-settings#access-control) to check that the repository's **Steward** setting is **On** or **On (including drafts)**. If the repository had no `steward:` block until now, wait up to an hour. Then comment `@claude steward` from an account with write access |
| `PR Steward can't read this repository's settings for bots` | Fix the `steward:` block in `.claude/skills/steward/SKILL.md` as the comment says. Also check that each bot is written in the form `bot:renovate`, that the `bot_authors` list has at most 20 bots and omits `bot:claude`, and that the block has no key other than `bot_authors`, `max_usd_per_pr`, and `allow_auto_merge` |
| `PR Steward didn't start: it pushes commits to a pull request's branch` | PR Steward can't tell from GitHub that the bot created the pull request's branch or pushed to it last. This comment can appear after a person pushes to the branch. If you want PR Steward to push to that branch as well, comment `@claude steward` |
| `PR Steward didn't start: this pull request has auto-merge on` | See [Pull requests from bots with auto-merge on](/docs/en/pr-steward-setup#pull-requests-from-bots-with-auto-merge-on) |
| `PR Steward didn't start: it doesn't start by itself on a pull request from github-actions[bot]` | To start PR Steward on that pull request, comment `@claude steward` |
| `Claude PR Steward: I've used up this repository's limit for a bot's pull request, so I've stopped.` | Finish the work yourself, or comment `@claude steward` to start again with the full [limit](/docs/en/pr-steward-setup#spending-limit-for-pull-requests-from-bots) |

### Comments when PR Steward stops or pauses

Comments PR Steward posts when it stops or pauses are listed here by their opening words, with what they mean and what to do:

| Comment says | What it means | What to do |
| :- | :- | :- |
| `PR Steward is paused on this pull request: this repository has reached its monthly spend limit` | PR Steward's spend reached the [repository's monthly spend limit](/docs/en/code-review-costs#set-a-monthly-spend-limit-for-a-repository) | Ask an Owner to raise the limit, or wait for the first of the month (UTC). Then push to the pull request or comment on it |
| `Claude PR Steward: I've stopped watching this pull request because this repository has reached its monthly spend limit` | PR Steward runs in a self-hosted environment, and its spend reached the [repository's monthly spend limit](/docs/en/code-review-costs#set-a-monthly-spend-limit-for-a-repository) | Ask an Owner to raise the limit, or wait for the first of the month (UTC). Then start PR Steward again as the comment says |
| `PR Steward is paused on this pull request` | Usage credits ran out while PR Steward was working, or billing setup is unfinished, as the comment says | Ask an Owner to add usage credits or raise the spend limit, or to finish billing setup as the comment describes. PR Steward picks up again at the next push or comment |
| `Claude PR Steward stopped watching this pull request: this session's spend reached the repository's PR Steward budget` | This session reached the [spend cap](/docs/en/pr-steward-setup#set-pr-steward’s-spend-limits) that's set for the repository | Finish the remaining work yourself, or add the `claude-pr-steward-watching` label again to start a new session |
| `Claude PR Steward stopped watching this pull request because several of its requests to the model were declined` | PR Steward stopped so that it wouldn't keep sending requests that were being declined | Finish the remaining work yourself, or start PR Steward again if the comment says how. A new session is [billed as usual](/docs/en/pr-steward#what-pr-steward-costs), and it can also stop if its requests keep being declined |
| `Claude PR Steward stopped watching this pull request because your organization's PR Steward settings no longer cover it` | An Owner or Claude Ship admin turned off PR Steward, or removed the repository or the author | Ask an Owner or Claude Ship admin to change the settings back. After they do, add the label or comment `@claude steward` |
| `Claude PR Steward stopped watching this pull request because for <N> days no person has commented or reviewed here` | No person has commented or reviewed, and nobody but PR Steward has pushed, for the number of days that the comment gives | Add the label or comment `@claude steward` |

## Auto-fix is unavailable

In a repository where PR Steward works on your pull requests, the **Auto-fix** toggle on a cloud session is unavailable. If you ask to auto-fix a pull request that PR Steward is watching, the request fails. At claude.ai/code, the message is `PR Steward is already watching this PR.` To use [auto-fix](/docs/en/claude-code-on-the-web#auto-fix-pull-requests) in that repository, turn PR Steward off for yourself:

* **Later pull requests**: set [your own PR Steward option](/docs/en/pr-steward-pull-requests#turn-off-or-limit-pr-steward-on-all-your-pull-requests) to **Off**, which covers your pull requests in every repository
* **A pull request that PR Steward is already watching**: also [stop PR Steward there](/docs/en/pr-steward-pull-requests#start-or-stop-pr-steward-on-one-pull-request)

## Messages while you set up PR Steward

While you [set up PR Steward](/docs/en/pr-steward-setup), you can see these messages on the [**Claude Ship**](https://claude.ai/admin-settings/claude-ship) page:

| What you see | What to do |
| :- | :- |
| **The GitHub connector is not enabled for your organization.** | Turn on the connector at [**Organization settings > Connectors**](https://claude.ai/admin-settings/connectors) |
| A repository is missing from the list of repositories when you click **Add** | Go to [**Organization settings > Git providers**](https://claude.ai/admin-settings/source-control), install the [Claude GitHub App](https://github.com/apps/claude) on your GitHub organization, and include the repository |
| A message that says your GitHub account "cannot push to that repository", or that adding it "needs write access" | Connect an account that can push, or ask an Owner or Claude Ship admin who can push to do it |
| `PR Steward can't be enabled right now: billing setup is temporarily unavailable` | Try again in a few minutes |
| **PR Steward isn’t available for your organization.** | Check the [requirements](/docs/en/pr-steward#availability). If [**Runs for**](/docs/en/pr-steward-setup#turn-on-pr-steward-and-add-repositories) is **Listed users only**, add a username |
| **PR Steward is on but not watching any repositories yet.** | [Turn on PR Steward for a repository](/docs/en/pr-steward-setup#turn-on-pr-steward-and-add-repositories) |

## Related resources

* [Work with PR Steward on a pull request](/docs/en/pr-steward-pull-requests)
* [Set up PR Steward](/docs/en/pr-steward-setup)
* [PR Steward](/docs/en/pr-steward)