# How Claude Code uses prompt caching
Source: https://code.claude.com/docs/en/prompt-caching

See why a model switch triggers a slow uncached turn in Claude Code, what `/compact` costs, and how to check your prompt cache hit rate.

Prompt caching makes Claude Code faster and more cost-efficient. Without caching, the API would reprocess your full history on every turn. With caching, it reuses what it already processed, bills the re-read at the [cached token rate](https://platform.claude.com/docs/en/about-claude/pricing), and fully processes only what changed.

Claude Code handles prompt caching for you, unless you [disable it](#disable-prompt-caching). It is still useful to know how prompt caching works, because some actions invalidate the cache and make the next response slower and more expensive while it rebuilds. This page covers which actions those are, why some settings wait for a restart to apply, and how to check cache performance when usage looks high.

## How the cache is organized

Each time you send a message in Claude Code, it makes a new API request. The model doesn't remember anything between requests, so it reads the full context each time. That context is the system prompt, your project context, every prior message and tool result, and your new message.

The API caches by matching the start of each request, called the prefix, against content it recently processed. On a normal turn, the prefix is the entire previous request and only the latest exchange is new. The match is exact, so a change anywhere in the prefix recomputes everything after it. There is no per-file or per-segment caching. See [how prompt caching works](https://platform.claude.com/docs/en/build-with-claude/prompt-caching#how-prompt-caching-works) in the API reference for the underlying mechanism.

![Four turns shown as growing horizontal bars. Each turn's request contains everything from the previous turn plus the latest exchange appended at the end. On turns two and three, the unchanged prefix is read from cache and only the new exchange is processed. On turn four, the system prompt changed, so the prefix no longer matches and the entire request is reprocessed and written.](https://mintcdn.com/claude-code/YB7cfQ3GGHWloF2k/images/prompt-caching-prefix.svg?fit=max\&auto=format\&n=YB7cfQ3GGHWloF2k\&q=85\&s=b7de545451b03b61b1164dc1f8749e81)

To get the most out of prefix matching, Claude Code orders each request so content that rarely changes between turns comes first:

| Layer | Content | Changes when |
| - | - | - |
| System prompt | Core instructions, tool definitions | The set of loaded tool definitions changes |
| Project context | CLAUDE.md, auto memory, unscoped rules | Session starts, or after `/clear` or `/compact` |
| Conversation | Your messages, Claude's responses, tool results | Every turn |

An addition to the conversation layer leaves the system prompt and project context cached. A change to the system prompt invalidates everything, because all later content now sits behind a different prefix. The third column gives common triggers rather than an exhaustive list, and the sections below cover the full set.

The prefix-match rule explains most of the behaviors on this page. [Plan mode](/docs/en/permission-modes#analyze-before-you-edit-with-plan-mode) and [skill loading](/docs/en/skills#skill-content-lifecycle), for example, append their instructions as conversation messages, so the cached prefix stays intact.

Two settings don't appear in the layer table but still affect what stays cached:

* **Model**: each model has its own cache. Switching models recomputes the entire request even when the content is identical. See [Switching models](#switching-models) below.
* **Effort level**: on most models, each effort level has its own cache, so changing effort mid-session recomputes the entire request. See [Changing effort level](#changing-effort-level) for the models that keep the cache.

> [!TIP]
>
> Pick your model and effort level at the top of a session, then save `/compact` for natural breaks between tasks. The fewer changes you make mid-task, the higher your cache hit rate.

### Where the cache lives

Caching happens server-side, in whichever infrastructure serves your model. Where that is depends on how you authenticate:

* **API key, Claude subscription, or [Claude Platform on AWS](/docs/en/claude-platform-on-aws)**: the cache lives in Anthropic's infrastructure, accessed through the [Claude API](https://platform.claude.com/docs)
* **Amazon Bedrock or Google Cloud's Agent Platform**: the cache lives in your cloud provider's serving infrastructure
* **Microsoft Foundry**: depends on the deployment's [hosting option](https://platform.claude.com/docs/en/build-with-claude/claude-in-microsoft-foundry#hosting-options). Hosted on Azure deployments are served on Azure infrastructure; Hosted on Anthropic deployments are served on Anthropic's infrastructure
* **Custom `ANTHROPIC_BASE_URL` or [LLM gateway](/docs/en/llm-gateway)**: the cache lives wherever your requests are forwarded, and whether caching works depends on the gateway

Claude Code also appends system context mid-conversation, such as file-change notices, and marks that block for caching on every provider and connection unless you set [`CLAUDE_CODE_DISABLE_EXPERIMENTAL_BETAS`](/docs/en/llm-gateway-protocol#disable-pre-release-capabilities), in which case that block is sent uncached.

At the provider's own endpoint, Amazon Bedrock and its [Mantle endpoint](/docs/en/amazon-bedrock#use-the-mantle-endpoint), Google Cloud's Agent Platform, and Microsoft Foundry cache the block the same way the Claude API does.

When your requests pass through an [LLM gateway](/docs/en/llm-gateway), a custom `ANTHROPIC_BASE_URL`, or a cloud provider base-URL override such as [`ANTHROPIC_BEDROCK_BASE_URL`](/docs/en/env-vars), what stays cached depends on how the gateway handles the [`cache_control` markers](https://platform.claude.com/docs/en/build-with-claude/prompt-caching#explicit-cache-breakpoints) Claude Code sends:

* **Forwards them unchanged**: the block and your conversation cache the same as at the provider's own endpoint.
* **Rejects the marked request with a `400` error naming `cache_control`**: Claude Code re-sends the request with the marker moved off the block and onto your last conversation message, and keeps it there until Claude Code exits. The block bills as uncached input; your conversation stays cached.
* **Removes the markers while returning success**: your entire conversation history bills as uncached input on every turn. A gateway that converts block-form system content to a plain string drops the marker the same way.

For what each provider stores and processes, see [data usage](/docs/en/data-usage). Wherever the cache lives, entries expire after a period of inactivity, and [Cache lifetime](#cache-lifetime) below covers the TTL and how to extend it.

## Actions that invalidate the cache

These actions can cause the next request to miss part or all of the cache. You see a one-time slower, more expensive turn, after which the new prefix is cached. Most of them are avoidable mid-task once you know they have a cost. A model switch can feel free until you notice the slower turn that follows.

* [Switching models](#switching-models)
* [Changing effort level](#changing-effort-level)
* [Turning on fast mode](#turning-on-fast-mode)
* [Connecting or removing an MCP server](#connecting-or-removing-an-mcp-server)
* [Enabling or disabling a plugin](#enabling-or-disabling-a-plugin)
* [Denying an entire tool](#denying-an-entire-tool)
* [Compacting the conversation](#compacting-the-conversation)
* [Accumulating many images](#accumulating-many-images)
* [Upgrading Claude Code](#upgrading-claude-code)

### Switching models

Each model has its own cache. Switching with [`/model`](/docs/en/model-config#setting-your-model) means the next request reads the entire conversation history with no cache hits, even though the content is identical.

When you run `/model` at the terminal, Claude Code asks you to confirm only while the cache is [still warm](#cache-lifetime) and the new model didn't produce the last response.

You can also require this confirmation or skip it with a [PreModelSwitch hook](/docs/en/hooks#premodelswitch-decision-control).

These features also switch models, so the next request starts a fresh cache:

* **[`opusplan`](/docs/en/model-config#opusplan-model-setting)**: can switch between Opus and Sonnet when you toggle plan mode
* **[Automatic model fallback](/docs/en/model-config#automatic-model-fallback)**: moves your session to a fallback model after a flagged request

#### Skills and commands that set a model

When a skill or command's [`model` value applies](/docs/en/skills#frontmatter-reference) and differs from the session's current model, that turn is a model switch. The next request reads the entire conversation history with no cache hits. The session model resumes on your next prompt. With `context: fork`, the value goes to a [subagent](/docs/en/skills#run-skills-in-a-subagent) with [its own cache](#subagents-and-the-cache) instead.

### Changing effort level

On most models, changing the [effort level](/docs/en/model-config#adjust-effort-level) mid-session means the next request reads the entire conversation history with no cache hits. While the cache is still warm, Claude Code asks you to confirm the change first.

#### Models that keep cached context when effort changes

On Fable 5.1 and later, Opus 5.5 and later, Sonnet 5.5 and later, and Haiku 5.5, your setup decides whether an effort change keeps the cache:

* **An API key or a Claude subscription**: by default, the cache stays intact and Claude Code [applies the new level](/docs/en/model-config#when-a-new-effort-level-starts) without asking
* **Amazon Bedrock, Google Cloud's Agent Platform, or a [Claude apps gateway](/docs/en/claude-apps-gateway)**: keeping the cache requires Claude Code v2.1.347 or later
* **You set [`CLAUDE_CODE_DISABLE_EXPERIMENTAL_BETAS`](/docs/en/llm-gateway-protocol#disable-pre-release-capabilities), or your organization has a HIPAA configuration**: the next request has no cache hits

### Turning on fast mode

[Fast mode](/docs/en/fast-mode) and standard speed keep separate caches, so after you turn fast mode on or off, the next request can't use what the other speed cached. The first time you turn fast mode on in a conversation, the whole conversation so far is billed as a [cache write](https://platform.claude.com/docs/en/about-claude/pricing#prompt-caching) at [fast mode pricing](/docs/en/fast-mode#understand-the-cost-tradeoff). To keep that cost small, turn it on at the start of a session.

* If you turn it on while Claude is working, that turn finishes at standard speed, and the charge applies to your next turn's first request.
* If running `/fast` also [switches your model](/docs/en/fast-mode#toggle-fast-mode), that [model switch](#switching-models) starts a fresh cache on its own from the next request in the running turn.

Each later toggle reads uncached whatever the speed you switch to doesn't have cached. Speed changes Claude Code makes on its own, such as the [fallback to standard speed](/docs/en/fast-mode#handle-rate-limits) after a rate limit and the return to fast mode later, count as toggles too.

### Connecting or removing an MCP server

Tool definitions sit in the system prompt layer, so the cache invalidates when the set of tool definitions in the request changes between turns. Toggling the [advisor tool](/docs/en/advisor) is an exception: its definition sits after the cache breakpoint, so enabling or disabling `/advisor` keeps the cached prefix intact. Whether an [MCP server](/docs/en/mcp) change does this depends on whether [tool search](/docs/en/mcp#scale-with-mcp-tool-search) defers the session's MCP tools, the default on supported models:

* **Tools deferred**: Claude Code keeps the tool list from the conversation's first request for the whole conversation, so a server connecting or disconnecting mid-session doesn't disturb anything already cached. A server that finishes connecting after the first request supplies its tools as deferred definitions that Claude loads on demand.
* **Tools loaded upfront**: adding a definition invalidates the cache, and so does removing one on purpose. This applies when tool search is [off or unavailable](/docs/en/mcp#configure-tool-search), such as on Google Cloud's Agent Platform models earlier than Opus 4.5, Sonnet 4.5, and Haiku 4.5.

Without tool search, whether a mid-session server change invalidates the cache depends on what changed. For each change, this table gives whether the cache is kept and what happens to the tool definitions in the next request.

| Mid-session change | Cache | Tool definitions in the next request |
| - | - | - |
| A server connects, or a [dynamic tool update](/docs/en/mcp#dynamic-tool-updates) adds tools | Invalidated | The new definitions are added |
| A server drops out with no action on your part, such as a stdio server's process exiting | Kept | The server's definitions stay unchanged |
| A remote server [reconnects automatically](/docs/en/mcp#automatic-reconnection) after its connection drops | Kept, unless a request sent while the server reconnects adds the `WaitForMcpServers` tool, which invalidates the cache once | The server's definitions stay unchanged. A request sent while the server reconnects can add `WaitForMcpServers` when the conversation hasn't listed it yet, and the tool then stays listed for the rest of the conversation |
| You remove a tool on purpose, such as with a [deny rule](#denying-an-entire-tool) or by disabling its server in `/mcp` | Invalidated | The definition is removed |

When you resume a conversation whose tools load into the prefix, one of its MCP servers can still be connecting as the first request goes out. If the transcript recorded that server's tool definitions, that request includes them as recorded, so it doesn't change when the server finishes connecting with the same tools.

### Enabling or disabling a plugin

When you enable or disable a [plugin](/docs/en/plugins/overview), what the change costs depends on which component types the plugin provides. The cases below cover each component type, when Claude Code applies the change, and what happens when you disable a plugin again in the same session.

#### Plugin components that keep the cache

Claude Code never invalidates the cache for a plugin's skills, commands, agents, hooks, monitors, or themes. It appends their content after the existing conversation, so the next request pays for that content and still reads everything before it from the cache.

#### Plugins that provide MCP servers

When you enable or disable a plugin that provides [MCP servers](/docs/en/plugins/components#mcp-servers), Claude Code follows the same rules as when you [connect or remove an MCP server](#connecting-or-removing-an-mcp-server).

#### Code intelligence plugins

When you enable a [code intelligence plugin](/docs/en/plugins/code-intelligence), Claude gets the [LSP tool](/docs/en/tools-reference#lsp-tool-behavior).

#### When plugin changes apply

A change you make in the `/plugin` menu goes through [`/reload-plugins`](/docs/en/plugins/cli-reference#reload-plugins), which Claude Code runs for you when you close the menu. Any cost comes on the first turn after the change applies. Claude Code can also apply a change on its own:

* For a plugin with a `command` source, Claude Code [can reload the plugin itself](/docs/en/plugins/loading#when-a-command-source-re-runs).
* When you [install a plugin from the `/plugin` interface](/docs/en/plugins/install#install-a-plugin), Claude Code can activate it during the install. The install summary tells you whether it did.
* When you [move the session with `/cd`](/docs/en/permissions#move-the-session-to-another-directory) on v2.1.246 or later, Claude Code applies the plugins the new directory's settings enable, apart from [ones that need an install](/docs/en/plugins/loading#enabled-in-project-settings-but-not-installed). The change is part of the move, without the full re-read warning that pauses a `/reload-plugins`.
* In interactive sessions, when you add or remove a plugin in a [folder of plugins](/docs/en/plugins/create#load-a-directory-or-archive-for-one-session) you passed with `--plugin-dir`, the change applies right away. If applying it would trigger a full re-read, Claude Code holds the change instead and shows a notice to run `/reload-plugins`. Requires Claude Code v2.1.265 or later.

When `/reload-plugins` runs and the reload would trigger a full re-read, Claude Code shows a warning and doesn't apply the reload. Run `/reload-plugins --force` to apply it anyway.

`/reload-plugins` also runs in sessions without an interactive terminal, such as the desktop app, the Agent SDK, and [non-interactive mode](/docs/en/headless) with `-p`, when you type it into the session directly. Requires Claude Code v2.1.260 or later. In those sessions the reload applies everything except [plugin MCP server changes](/docs/en/plugins/cli-reference#reload-plugins).

#### Plugins you enable and then disable in one session

When you disable a plugin you enabled earlier in the session, Claude Code restores the previous request shape. If that prefix is still within its [cache lifetime](#cache-lifetime), the next request reads the older cache entry instead of rebuilding.

### Denying an entire tool

If you add a bare tool name like `Bash` or `WebFetch` as a [deny rule](/docs/en/permissions#manage-permissions), Claude can't call that tool from your next request on, whether you add the rule through `/permissions` or by [editing a settings file directly](/docs/en/settings#when-edits-take-effect). That includes a rule you add through `/permissions` in the middle of a turn.

When [tool search](/docs/en/mcp#scale-with-mcp-tool-search) is active, which is the default on supported models, the request's tool definitions don't change and the cached prefix survives. When tool search is unavailable or disabled, Claude Code removes the definition from the next request, which invalidates the cache, and so does removing the rule later.

Only a deny rule that matches in the tool-name position blocks a tool this way: a bare tool name, the equivalent `Bash(*)` form, or a [tool-name glob](/docs/en/permissions#tool-name-wildcards) like `"*"`. A glob that matches only MCP tools, such as `"mcp__*"`, blocks those tools the same way. Scoped deny rules like `Bash(rm *)`, and all allow and ask rules, don't change which tools Claude sees. Claude Code checks them when Claude attempts a call, leaving the prefix intact.

### Compacting the conversation

[Compaction](/docs/en/context-window#what-survives-compaction) replaces your message history with a summary. This invalidates the conversation layer: the next request has a new, shorter history that doesn't share a prefix with the old one.

* **System prompt**: when the conversation's prompt is current, the next request reads this layer from the cache. If that prompt is out of date, such as after you [resume the conversation](#resuming-a-session), Claude Code switches to the current prompt and the next request rebuilds this layer's cache once.
* **Project context**: Claude Code reloads this layer from disk. It's cached together with the conversation, so after `/compact` or automatic compaction its cache is rebuilt even if its files are unchanged.

To produce the summary, Claude Code sends a separate request. The request repeats your conversation's system prompt, tools, and the history being summarized. It ends with a summarization instruction. While the cache is warm, that request reads your prefix from the cache. A mid-session `/compact` then costs a fraction of what the context size suggests and spends most of its time generating the summary.

After a break longer than the [cache lifetime](#cache-lifetime), there is no cache left to read, so the summarization request reprocesses that history as uncached input. This is why `/compact` costs the most when you [resume an old session](/docs/en/sessions#resume-a-session). In both the warm and cold cases, the turn after compaction rebuilds the conversation cache for only the much shorter history, so that turn isn't the slow part.

> [!TIP]
>
> Compaction works in your favor when the context you discard is content you no longer need. To choose when its overhead happens, run `/compact` at a natural break in your work, such as between tasks, instead of waiting for auto-compaction to trigger mid-task. If you've gone down a path you want to abandon entirely, [`/rewind`](#rewinding-the-conversation) to an earlier turn instead. Rewinding truncates back to a prefix that is already cached, rather than building a new one as compaction does.

If you leave a long conversation idle while it is on the [one-hour TTL](#which-ttl-each-request-gets), Claude Code can compact it. To turn idle compaction off, set [`idleCompaction`](/docs/en/settings-reference#idlecompaction) to `false`, which requires Claude Code v2.1.290 or later.

### Accumulating many images

The API limits how many images and PDFs each request can carry. For the current numbers, see [Request limits](https://platform.claude.com/docs/en/build-with-claude/vision#request-limits) in the API docs. Claude Code also caps the total size of the images and PDFs in a request, so large screenshots reach the limit with fewer images than small ones.

When the next request would pass either limit, Claude Code removes a batch of older images and PDFs from what it sends. Claude can no longer see the removed images. If Claude needs one of them, share it again.

Removing images changes the messages that held them, so the next request reprocesses the conversation from the earliest of those messages onward. Because Claude Code removes a batch at a time, you see one slower turn per batch rather than one with each new screenshot.

### Upgrading Claude Code

A new Claude Code version typically updates the system prompt or tool definitions, so the first conversation you start after an upgrade builds its cache from the top. [Auto-update](/docs/en/setup#auto-updates) downloads new versions in the background but applies them on the next launch, never mid-session, so you see this as an uncached first turn after restarting rather than a surprise during a session. Set `DISABLE_AUTOUPDATER=1` to control when upgrades apply.

> [!NOTE]
>
> For what it costs to resume a conversation you started before the upgrade, see [Resuming a session](#resuming-a-session).

## Actions that keep the cache

These actions either append to the end of the conversation or don't touch the request at all.

* [Editing files in your repository](#editing-files-in-your-repository)
* [Editing CLAUDE.md mid-session](#editing-claude-md-mid-session)
* [Switching between Manual and accept edits](#changing-permission-mode)
* [Changing output style](#changing-output-style)
* [Invoking skills and commands](#invoking-skills-and-commands)
* [Running `/recap`](#running-%2Frecap)
* [Rewinding the conversation](#rewinding-the-conversation)
* [Spawning a subagent](#subagents-and-the-cache)

### Editing files in your repository

When you edit a source file Claude already read, the cached prefix stays intact, because your edit doesn't change the copy already in the conversation.

### Editing CLAUDE.md mid-session

When you edit your project-root or user-level CLAUDE.md mid-session, the cached prefix stays intact. Claude Code reads these files at session start and holds them in memory. To reload them, run `/clear` or `/compact`, or restart Claude Code.

[Nested CLAUDE.md files in subdirectories](/docs/en/memory#how-claude-md-files-load) and [rules with `paths:` frontmatter](/docs/en/memory#path-specific-rules) load later, on demand. Editing one yourself before it loads takes effect. After it loads, the content is part of the conversation history, so a mid-session edit doesn't retroactively change it.

### Changing permission mode

Switching between the Manual and accept edits [permission modes](/docs/en/permission-modes) keeps the cache. With the [`opusplan`](/docs/en/model-config#opusplan-model-setting) model setting, entering or leaving plan mode can be a [model switch](#switching-models).

### Changing output style

When you switch [output styles](/docs/en/output-styles) mid-session with [`/output-style`](/docs/en/output-styles#change-your-output-style), `/config`, or the `outputStyle` setting, Claude uses the new style starting with your next message. Claude Code delivers the new style's instructions as a message in the conversation, so that request still reads the system prompt and the earlier conversation from the cache.

### Invoking skills and commands

[Skills](/docs/en/skills) and [commands](/docs/en/commands) inject their instructions as user messages at the point of invocation. Nothing earlier in the conversation changes. A skill or command whose [`model` value applies](/docs/en/skills#frontmatter-reference) can be a [model switch](#switching-models) for that turn.

### Running `/recap`

[`/recap`](/docs/en/interactive-mode#session-recap) generates a summary for display in your terminal. Unlike `/compact`, it appends the summary as command output rather than replacing your message history, so the cached prefix stays intact.

### Rewinding the conversation

[`/rewind`](/docs/en/checkpointing) truncates your conversation back to an earlier turn. The remaining history is the same content the cache was built from at that point, and the system prompt and project context layers are unchanged, so the next request hits the earlier cache entry. Every turn since then has read through that prefix, which kept the entry warm even if the original turn was longer ago than the TTL.

Restoring file checkpoints alongside the conversation has no separate effect on the cache.

## Resuming a session

When you [resume a session](/docs/en/sessions#resume-a-session), the next request reads from the cache whatever part of its prefix is unchanged and still within the [cache lifetime](#cache-lifetime). The layer table at the top of this page says what changes each layer.

The system prompt would change after a [Claude Code upgrade](#upgrading-claude-code) or with different [`--append-system-prompt`](/docs/en/cli-reference#system-prompt-flags) text on the resume. By default, the resumed conversation keeps the system prompt it started with, so its history still sits behind the same prompt, and the change takes effect once the conversation is compacted or in a new conversation. [System prompt flags in resumed conversations](/docs/en/cli-reference#system-prompt-flags-in-resumed-conversations) covers the cases where Claude Code rebuilds the prompt on every request instead.

## Cache lifetime

Cached prefixes expire after a period of inactivity. Each request that hits the cache resets the timer, so the cache stays warm as long as you keep working. After a long enough gap, the next request recomputes the full input and re-establishes the cache, which is why the first turn back after stepping away can be noticeably slower.

The time to live (TTL) controls how long a gap the cache survives. The API offers two: a five-minute TTL, and a [one-hour TTL](https://platform.claude.com/docs/en/build-with-claude/prompt-caching#1-hour-cache-duration) that keeps the cache warm through longer breaks but [charges a higher rate for cache writes](https://platform.claude.com/docs/en/build-with-claude/prompt-caching#pricing). The longer TTL helps when you leave a session idle and come back to it, because you skip the reprocessing an expired prefix costs. It costs more on short bursts of work that never idle past five minutes, where the higher write rate applies and the longer cache lifetime goes unused.

### Which TTL each request gets

Claude Code decides the TTL per request, and every request falls in one of two fixed buckets:

* **Main conversation**: your interactive turns, non-interactive `-p` runs, and Agent SDK turns, plus the helpers Claude Code runs inline with them
* **Everything else**: the requests Claude Code makes outside that conversation, such as [subagents](/docs/en/sub-agents), [workflows](/docs/en/workflows), in-process [teammates](/docs/en/agent-teams), forks, compaction, and session titles

Unless you choose a TTL yourself, Claude Code requests the one-hour TTL only on a Claude subscription within your plan's included usage. There it requests the hour for the main conversation, plus a small set of helper requests that Anthropic controls server-side. This table gives each bucket's default TTL under both kinds of billing.

| Request bucket | Claude subscription, within plan usage | Usage credits past your plan's limit, API key, or cloud provider |
| - | - | - |
| Main conversation | One hour | Five minutes |
| Everything else | Five minutes, except the server-controlled helper requests, which get one hour | Five minutes |

Once you go over your plan's usage limit and Claude Code draws on [usage credits](https://support.claude.com/en/articles/12429409-extra-usage-for-paid-claude-plans), you are billed for that usage, so Claude Code drops the main conversation to the five-minute TTL, which charges a lower rate for cache writes. To keep the one-hour TTL there, [choose the TTL yourself](#choose-the-ttl-yourself).

### Choose the TTL yourself

You can set a TTL for either bucket. Each control takes `5m` or `1h`, and Claude Code ignores any other value.

* **Main conversation**: the [`promptCacheTtl`](/docs/en/settings-reference#promptcachettl) setting, or the `CLAUDE_CODE_PROMPT_CACHE_TTL` [environment variable](/docs/en/env-vars)
* **Everything else**: the [`subagentPromptCacheTtl`](/docs/en/settings-reference#subagentpromptcachettl) setting, or the `CLAUDE_CODE_SUBAGENT_PROMPT_CACHE_TTL` environment variable

Both settings and both environment variables require Claude Code v2.1.242 or later. If you sign in with an API key or use a cloud provider, set `promptCacheTtl` to `1h` to give the main conversation a one-hour cache. Requests outside it keep the five-minute default until you choose a TTL for that bucket too.

When more than one control applies, Claude Code takes the first match in this order:

1. `FORCE_PROMPT_CACHING_5M=1`, which forces five minutes for both buckets
2. The bucket's environment variable
3. The bucket's setting
4. For a subagent's requests, the `cacheTtl` value in the subagent's [`experimental` frontmatter field](/docs/en/sub-agents#supported-frontmatter-fields), which requires Claude Code v2.1.248 or later. Claude Code ignores a `1h` there while your Claude subscription is using usage credits
5. `ENABLE_PROMPT_CACHING_1H=1`, which requests one hour for both buckets
6. The [default for the request's bucket](#which-ttl-each-request-gets)

Set `FORCE_PROMPT_CACHING_5M=1` when you're debugging cache behavior, comparing the two TTLs, or overriding a longer TTL set in [managed settings](/docs/en/managed-settings).

To confirm which TTL your main conversation's cache writes used, run `claude -p "hello" --output-format json` and read `usage.cache_creation` in the result. Claude Code reports one-hour cache writes under `ephemeral_1h_input_tokens` and five-minute cache writes under `ephemeral_5m_input_tokens`.

To get one hour through a gateway or on Amazon Bedrock:

* **LLM gateway you set with `ANTHROPIC_BASE_URL`**: part of the one-hour request travels in the `anthropic-beta` header, so configure the gateway to [forward that header unchanged](/docs/en/llm-gateway-protocol#request-headers)
* **[Claude apps gateway](/docs/en/claude-apps-gateway)**: ask your administrator to request the one-hour TTL in a [gateway policy](/docs/en/claude-apps-gateway-config#one-hour-prompt-cache)
* **Amazon Bedrock**: prompt caching support, minimum cacheable prefix length, and one-hour TTL availability all vary by model. If cache token counts stay at zero, check [supported models, regions, and limits](https://docs.aws.amazon.com/bedrock/latest/userguide/prompt-caching.html#prompt-caching-models) in the Amazon Bedrock documentation.

## Cache scope

In Claude Code, the cache is effectively scoped to one machine and directory. The system prompt embeds your auto memory paths, and the conversation opens with an announcement of the working directory, platform, shell, and OS version. Two sessions in different directories therefore build different prefixes and miss each other's cache.

* Sessions you run in parallel in the same directory build matching prefixes and can read each other's cache.
* Sequential sessions share the prefix only when the git status snapshot taken at startup matches, since each conversation also carries the branch and recent commits from that snapshot.

The underlying API cache is broader. Caches are isolated between organizations, and on some providers, [between workspaces within an organization](https://platform.claude.com/docs/en/build-with-claude/prompt-caching#cache-storage-and-sharing). Within those boundaries, two requests share a cache only when their model, [speed](#turning-on-fast-mode), and prefix match.

For Agent SDK callers running fleets of automated processes, see [improve prompt caching across users and machines](/docs/en/agent-sdk/modifying-system-prompts#improve-prompt-caching-across-users-and-machines) to move the auto memory location out of the system prompt.

## Check cache performance

Cache performance shows up as two token counts the API reports on every response. The most direct way to watch them live is a [statusline script](/docs/en/statusline) that reads the `current_usage` object:

| Field | Meaning |
| - | - |
| `cache_creation_input_tokens` | Tokens written to the cache on this turn, billed at the cache write rate |
| `cache_read_input_tokens` | Tokens served from cache on this turn, billed at the model's [cached token rate](https://platform.claude.com/docs/en/about-claude/pricing), below the standard input rate |

A high read-to-creation ratio means caching is working well. If creation stays high turn after turn, something is changing in your prefix. The [actions that invalidate the cache](#actions-that-invalidate-the-cache) section lists the usual causes.

For a per-session summary, run `/usage`. After the main conversation's first response, Claude Code adds a [`Prompt cache (main)` line](/docs/en/costs#prompt-cache-statistics) to the Session block, showing the session's hit ratio, miss count, and whether the cache is warm right now. A status line script can read the same numbers from the [`prompt_cache` object](/docs/en/statusline#prompt-cache-fields). Both require Claude Code v2.1.251 or later.

The `Prompt cache (main)` line also names the likely cause of the last miss when Claude Code can identify one, for example `likely cause: tool definitions changed`. The likely-cause text requires Claude Code v2.1.260 or later.

For visibility across an organization, the OpenTelemetry exporter reports cache read and creation tokens per user and session. See [Monitor usage](/docs/en/monitoring-usage) for the metric and event attribute reference.

### Check the prompt cache in VS Code

In the [VS Code extension](/docs/en/vs-code), the chat panel's prompt box tracks how much time the prompt cache has left.

**Prompt cache clock**: a clock icon in the prompt box estimates how much time the conversation's [prompt cache](#how-the-cache-is-organized) has left before it expires. It counts down from the cache's five-minute or one-hour [lifetime](#cache-lifetime), and each response that uses the cache restarts the countdown. Apart from compaction, the [actions that invalidate the cache](#actions-that-invalidate-the-cache) don't reset the clock.

Where you see the minutes left in the countdown depends on the **New Look** setting:

* With the [**New Look** setting](/docs/en/vs-code-settings#turn-the-new-look-on-or-off) off, the icon shows the minutes left during the countdown, such as **12m**.
* With the **New Look** setting on, the icon stays hidden during the countdown, so hover over the model name in the prompt box to see the minutes left. After you change the model, effort level, thinking, or fast mode, the countdown continues, but you don't see the minutes until the next response.

When the countdown runs out, or right after the conversation is [compacted](#compacting-the-conversation), you see the icon without minutes until the next response. After the countdown, the cache has likely expired, so the response to your next message can be slower and more expensive while the cache rebuilds. If the five-minute lifetime keeps running out between your messages, see [Choose the TTL yourself](#choose-the-ttl-yourself).

## Subagents and the cache

A [subagent](/docs/en/sub-agents) starts its own conversation with its own system prompt and tool set, separate from the parent's. Its first request doesn't read the parent's cache, because the two prefixes differ, and it warms a cache of its own across its turns. Subagents fall outside the main-conversation [TTL bucket](#which-ttl-each-request-gets), so they get five minutes even on a subscription until you [choose a longer one](#choose-the-ttl-yourself).

The parent's cache is unaffected. From the parent's side, the subagent's call and result append to the conversation, leaving the parent's prefix intact.

A [fork](/docs/en/sub-agents#fork-the-current-conversation), by contrast, inherits the parent's system prompt, tools, and conversation history exactly, so its first request reads the parent's cache.

Other requests can also read a prefix that an earlier request cached:

* **Session copies**: a session you [copy with `/fork`](/docs/en/agent-view#copy-the-session-with-%2Ffork) receives its isolation instruction as a message at the end of the copied conversation, so the cache that the original conversation built stays intact.
* **Compaction**: the summarization call described in [Compacting the conversation](#compacting-the-conversation) uses the same prefix-sharing approach.
* **Resumed subagents**: when Claude [resumes a subagent](/docs/en/sub-agents#resume-subagents), the resumed run's first request can read the cache the original run warmed.
* **Workflow fan-outs**: in a [workflow fan-out](/docs/en/workflows#prompt-caching-in-a-fan-out) of same-prefix agents, Claude Code holds all but the first for up to 5 seconds by default, so their first requests can read the prefix that the first agent cached.

## Disable prompt caching

Disabling caching is occasionally useful when debugging caching behavior with a specific model or provider. To turn it off, set one of these environment variables to `1`:

| Variable | Effect |
| - | - |
| `DISABLE_PROMPT_CACHING` | Disable for all models |
| `DISABLE_PROMPT_CACHING_HAIKU` | Disable for the default Haiku model |
| `DISABLE_PROMPT_CACHING_SONNET` | Disable for the default Sonnet model |
| `DISABLE_PROMPT_CACHING_OPUS` | Disable for the default Opus model |
| `DISABLE_PROMPT_CACHING_FABLE` | Disable for Fable only |

The `DISABLE_PROMPT_CACHING_HAIKU` variable applies to the default Haiku model, the model the `haiku` alias resolves to. It disables caching wherever that model runs, including the main conversation when it is your main model. Covering the main conversation requires Claude Code v2.1.283 or later.

The Sonnet and Opus variables cover only your [default version](/docs/en/model-config#model-aliases) of that model. For example, if your default Sonnet is Sonnet 5.6, `DISABLE_PROMPT_CACHING_SONNET` leaves caching on for Sonnet 5. To turn caching off for another version, set `DISABLE_PROMPT_CACHING`.

### Set caching policy for an organization

To turn caching off for your organization, set `DISABLE_PROMPT_CACHING` in [managed settings](/docs/en/managed-settings):

```json managed-settings.json theme={null}
{
  "env": {
    "DISABLE_PROMPT_CACHING": "1"
  }
}
```

To set [how long the main conversation's cache lasts](#choose-the-ttl-yourself) instead, set `CLAUDE_CODE_PROMPT_CACHE_TTL` in the `env` block of managed settings.

## Related resources

* [Lessons from building Claude Code: Prompt caching is everything](https://claude.com/blog/lessons-from-building-claude-code-prompt-caching-is-everything): the design rationale for plan mode, deferred tool loading, and compaction
* [Explore the context window](/docs/en/context-window): what loads into context and when
* [Reduce token usage](/docs/en/costs#reduce-token-usage): strategies beyond caching for managing context size
* [Track and reduce costs](/docs/en/agent-sdk/cost-tracking): cache token tracking and TTL configuration for Agent SDK callers
* [Prompt caching](https://platform.claude.com/docs/en/build-with-claude/prompt-caching): the underlying API mechanism, breakpoints, and pricing