# Prompt library
Source: https://code.claude.com/docs/en/prompt-library

Copy-paste prompts for Claude Code, tagged by task and role.

This is a library of prompts to copy into Claude Code. Use it to explore ways of working you haven't tried, or when you're not sure where to start.

The prompts are collected from various Anthropic guides, including [Common workflows](/docs/en/common-workflows), [Best practices](/docs/en/best-practices), and [How Anthropic teams use Claude Code](https://claude.com/blog/how-anthropic-teams-use-claude-code). They're starting points rather than scripts. Select a prompt's title and read **Why this works** to see the pattern behind it so you can write your own.

Replace details such as file names and numbers with your own before you send one of these example prompts to Claude Code.

* **Get oriented in a new repository**: `give me an overview of this codebase: architecture, key directories, and how the pieces connect`
* **Explain unfamiliar code**: `explain what src/scheduler/queue.ts does and how data flows through it. write it up as an HTML page with a diagram, then open it in my browser`
* **Find where something happens**: `where do we validate uploaded file types?`
* **Check what breaks before you delete**: `what would break if I deleted the retryWithBackoff helper?`
* **Trace how code evolved**: `look through the commit history of internal/auth/session.go and summarize how it evolved and why`
* **Scope a change before you start**: `which files would I need to touch to add a dark mode toggle to settings?`
* **Ask the codebase a product question**: `I am a PM. walk me through what happens when a user clicks Export to PDF, from the UI down to the result`
* **Plan a multi-file change before touching code**: `plan how to refactor the payment module to support multiple currencies. list the files you would change, but don't edit anything yet`
* **Draft a spec by interview**: `I want to build per-workspace rate limits. interview me about implementation, UX, edge cases, and tradeoffs until we have covered everything, then write the spec to SPEC.md`
* **Turn a meeting into tickets**
  * Needs: your issue tracker added as a [claude.ai connector](/docs/en/mcp#use-mcp-servers-from-claude-ai) or [MCP server](/docs/en/mcp).
  * `read @meeting-notes.md and write up the action items, then create a ticket in our issue tracker for each one, with acceptance criteria`
* **Map edge cases before building**: `list the error states, empty states, and edge cases for the file upload flow that the design needs to cover`
* **Turn a mockup into a working prototype**
  * Paste, drag, or @-mention your mockup image, then send this:
  * `here is a mockup. build a working prototype I can click through, matching the layout and states shown`
* **Implement from a screenshot and self-check**
  * Needs: a way for Claude to render and screenshot the result. The [Desktop app](/docs/en/desktop#preview-your-app) has this built in. In the terminal, install the [Chrome extension](/docs/en/chrome) or a Playwright [MCP](/docs/en/mcp) server.
  * Paste, drag, or @-mention your design image, then send this:
  * `implement this design, then take a screenshot of the result, compare it to the original, and fix any differences`
* **Follow an existing pattern**: `look at how the existing webhook handler is implemented to understand the pattern, then build a payments webhook handler the same way`
* **Generate docs for undocumented code**: `find the public functions in src/auth/ without JSDoc comments and add them, matching the style already used in the file`
* **Add a small, well-defined feature**: `add a /health endpoint that returns the app version and uptime`
* **Build a small internal tool from scratch**: `create a drag-and-drop Kanban board with three columns using HTML, CSS, and vanilla JavaScript, then open it in my browser`
* **Work an issue end to end**
  * Needs: the [gh CLI](https://cli.github.com) authenticated, or GitHub added as a [claude.ai connector](/docs/en/mcp#use-mcp-servers-from-claude-ai).
  * `read issue #312, implement the fix, and run the tests`
* **Find and update copy across the codebase**: `find every place we say "Sign up free" or a close variant, show me each one in context, then update them all to "Start free trial". leave tests and the changelog alone`
* **Draft a document from past examples**: `read the privacy impact assessments in legal/pia/ to learn the structure and voice, then draft a new one for the new analytics integration`
* **Write tests, run them, fix failures**: `write tests for app/parsers/feed.py, run them, and fix any failures`
* **Drive implementation from tests**: `write tests for the password reset flow first, then implement it until they pass`
* **Fill gaps from a coverage report**: `read coverage/coverage-summary.json and add tests for the lowest-covered files until each is above 80%`
* **Migrate a pattern across the codebase**: `migrate everything from the old logging API to the structured logger: identify every place that needs to change, then make the changes`
* **Port code to another language**: `port this Python module to Rust, keeping the same public API and test behavior`
* **Optimize against a measurable target**: `optimize the search query to bring p95 latency from 2s down to under 500ms`
* **Fix a precise visual bug**: `the login button extends 20px beyond the card border on mobile. fix it.`
* **Review your changes before you commit**: `review my uncommitted changes and flag anything that looks risky before I commit`
* **Review a pull request**
  * Needs: the [gh CLI](https://cli.github.com) authenticated, or GitHub added as a [claude.ai connector](/docs/en/mcp#use-mcp-servers-from-claude-ai).
  * `review PR #247 and summarize what changed, then list any concerns`
* **Review infrastructure changes before applying**
  * Paste your plan output into the prompt first, then send this:
  * `here is my Terraform plan output. what is this going to do, and is anything here going to cause problems?`
* **Run a security review with a subagent**: `use a subagent to review src/api/ for security issues and report what it finds`
* **Catch issues before formal review**: `review launch-post.md for unsupported claims, missing attributions, and brand-guideline issues and list anything I should fix before it goes to legal`
* **Course-correct a wrong approach**: `that is not right: the function signature needs to stay backward-compatible. try a different approach`
* **Narrow the scope of a change**: `that is too much. keep only the changes to the validation logic in src/forms/ and undo your other edits`
* **Turn a correction into a rule**: `you keep using default exports when this project uses named exports. add a rule to CLAUDE.md so this stops happening`
* **Resolve merge conflicts**: `resolve the merge conflicts in this branch and explain what you kept from each side`
* **Commit with a generated message**: `commit these changes with a message that summarizes what I did`
* **Open a pull request from a ticket**
  * Needs: your issue tracker added as a [claude.ai connector](/docs/en/mcp#use-mcp-servers-from-claude-ai) or [MCP server](/docs/en/mcp).
  * `find the ticket about the login timeout in our issue tracker and open a PR that implements it`
* **Draft release notes from git history**: `compare v2.3.0 to v2.4.0 and draft release notes grouped by feature, fix, and breaking change`
* **Write a CI workflow**: `write a GitHub Actions workflow that runs the tests and deploys to staging on every push to main`
* **Find and fix a failing test**: `the UserAuth test is failing, find out why and fix it`
* **Investigate a reported error**: `users are seeing 500 errors on /api/settings. investigate and tell me what is going on`
* **Fix a build error at the root**
  * Paste the error output into the prompt first, then send this:
  * `here is a build error. fix the root cause and verify the build succeeds`
* **Investigate a production incident**: `the checkout endpoint started returning 500s an hour ago. check the logs, recent deploys, and config changes, then tell me the most likely cause`
* **Diagnose from a console screenshot**
  * Paste, drag, or @-mention your screenshot, then send this:
  * `here is a screenshot of our Kubernetes dashboard. walk me through why this pod is failing and give me the exact commands to fix it`
* **Query logs in plain English**
  * Needs: your data warehouse or log store added as a [claude.ai connector](/docs/en/mcp#use-mcp-servers-from-claude-ai) or [MCP server](/docs/en/mcp).
  * `show me all failed logins for the auth service over the past 24 hours. write the query, run it, and tell me what stands out`
* **Analyze a data file**
  * Drag your file into the prompt, or replace the path below with an @-mention of your own:
  * `read @reports/q1-signups.csv, summarize the key patterns, and write the results to an HTML page with charts, then open it in my browser`
* **Generate variations from performance data**
  * Drag your file into the prompt, or replace the path below with an @-mention of your own:
  * `read @ads-performance.csv, find the underperforming headlines, and generate 20 new variations that stay under 90 characters`
* **Turn a recurring task into a skill**: `create a /precommit skill for this project that runs the linter and tests, then drafts a commit message`
* **Add a hook for repeat behavior**: `write a hook that runs prettier after every edit to a .ts or .tsx file`
* **Connect a tool with MCP**: `connect our error tracker via MCP so you can read its stack traces directly`
* **Capture what to remember for next time**: `summarize what we did this session and suggest what to add to CLAUDE.md`

## What makes these prompts work

The prompts above share a few patterns. Recognizing them helps you adapt any prompt here to your own task.

**Describe the outcome, not the steps.** Say what you want and let Claude find the files. The prompt below works without naming a single file path.

```text wrap theme={null}
add rate limiting to the public API and make sure existing tests still pass
```

**Give it a way to check its own work.** Ask for run, test, compare, or verify in the same prompt so Claude iterates instead of stopping after one attempt. To check the finished change against the running app, run [`/verify`](/docs/en/skills#run-and-verify-your-app).

```text wrap theme={null}
write the migration, run it against the dev database, and confirm the schema matches
```

**Point at a reference.** Name an existing file, test, or pattern to match so the new code is consistent with what you already have.

```text wrap theme={null}
add a settings page that follows the same layout as the profile page
```

**State the measurable target.** When the goal is performance or coverage, give the metric and threshold so completion is unambiguous.

```text wrap theme={null}
get the bundle size under 200KB and show me what you removed
```

**Give it the artifact.** Paste errors, logs, screenshots, and plan output directly in the prompt, or type `@` to reference a file. Claude reads the source instead of your description of it.

```text wrap theme={null}
why is the build failing? @build.log
```

**Say how you want the answer.** Name the format, length, or audience so the explanation fits how you'll use it. To make a format the default for every response, set an [output style](/docs/en/output-styles).

```text wrap theme={null}
explain how the payment retry logic works as an HTML page with a diagram, then open it in my browser
```

For more on each pattern, see [best practices](/docs/en/best-practices).

## Where these come from

These prompts are based on patterns from published Anthropic resources:

* [Common workflows](/docs/en/common-workflows): step-by-step guides for the core tasks
* [Best practices](/docs/en/best-practices): prompting patterns and project setup
* [How Anthropic teams use Claude Code](https://claude.com/blog/how-anthropic-teams-use-claude-code): real workflows from engineering, product, design, and data teams, with deep dives on [legal](https://claude.com/blog/how-anthropic-uses-claude-legal), [marketing](https://claude.com/blog/how-anthropic-uses-claude-marketing), and [cybersecurity](https://claude.com/blog/how-anthropic-uses-claude-cybersecurity)
* [Scaling agentic coding guide](https://resources.anthropic.com/hubfs/Scaling%20agentic%20coding%20across%20your%20organization.pdf): the enterprise adoption guide

For video walkthroughs of these patterns, see the free [Claude Code in Action](https://academy.claude.com/courses/claude-code-in-action) course on [Claude Academy](https://academy.claude.com/).

## Related resources

The prompts on this page are starting points. Once one works for your project, the next step is making it repeatable: save it as a [skill](/docs/en/skills) so anyone on your team can run it as a `/command`, and record the conventions Claude learned in [CLAUDE.md](/docs/en/memory) so every session starts with that context instead of Claude relearning it. For larger or riskier changes, [plan mode](/docs/en/permission-modes#analyze-before-you-edit-with-plan-mode) shows you the file list before any edits happen.

If you're introducing Claude Code across a team, see [administration](/docs/en/admin-setup) for managed settings and policy, and [costs and usage](/docs/en/costs) for how this work is billed on your plan.