# Quickstart
Source: https://code.claude.com/docs/en/quickstart

Install Claude Code in your terminal, sign in, and use the CLI to explore your codebase and make your first code change.

This quickstart covers Claude Code in your terminal: installing the CLI, signing in from your first session, and using it for common development tasks in your own project.

## Before you begin

Make sure you have:

* A terminal or command prompt open
* A code project to work with
* A [Claude plan](https://claude.com/pricing?utm_source=claude_code\&utm_medium=docs\&utm_content=quickstart_prereq) that includes Claude Code, a [Claude Console](https://platform.claude.com/) account, or access through a [supported cloud provider](/docs/en/third-party-integrations)

> [!NOTE]
>
> These cases are covered on other pages:
>
> * **Never used a terminal before**: start with the [terminal guide](/docs/en/terminal-guide)
> * **Want Claude Code somewhere other than the terminal**: Claude Code is also available on the [web](https://claude.ai/code), as a [desktop app](/docs/en/desktop), in [VS Code](/docs/en/vs-code) and [JetBrains IDEs](/docs/en/jetbrains), and in CI/CD with [GitHub Actions](/docs/en/github-actions) and [GitLab](/docs/en/gitlab-ci-cd). See [all interfaces](/docs/en/overview#use-claude-code-everywhere).

## Step 1: Install Claude Code

To install Claude Code, open a terminal and run the command for your system. If you haven't used a terminal before, the [terminal guide](/docs/en/terminal-guide) shows how to open one and paste the command.

> [tab] Native Install (Recommended)
>
> **macOS, Linux, WSL:**
>
> ```bash theme={null}
> curl -fsSL https://claude.ai/install.sh | bash
> ```
>
> On Windows, your prompt shows `PS C:\` when you're in PowerShell and `C:\` without the `PS` when you're in CMD.
>
> **Windows PowerShell:**
>
> ```powershell theme={null}
> irm https://claude.ai/install.ps1 | iex
> ```
>
> **Windows CMD:**
>
> ```batch theme={null}
> curl -fsSL https://claude.ai/install.cmd -o install.cmd && install.cmd && del install.cmd
> ```
>
> The install command shows no progress while it downloads Claude Code. When the installer finishes, open a new terminal window and run `claude --version`. A working installation prints a version number.
>
> If the install or `claude --version` fails, the fix depends on the error:
>
> * **`command not found` or `not recognized` for `claude`**: see [Verify your PATH](/docs/en/troubleshoot-install#verify-your-path).
> * **`The token '&&' is not a valid statement separator`**: you're in PowerShell, so run the PowerShell command.
> * **`'irm' is not recognized as an internal or external command`**: you're in CMD, so run the CMD command.
> * **`syntax error near unexpected token '<'`, a `403`, or any other error**: see [Troubleshoot installation](/docs/en/troubleshoot-install#find-your-error) to match the error to a fix and for alternative install methods.
>
> [Git for Windows](https://git-scm.com/downloads/win) is recommended on native Windows so Claude Code can use the Bash tool. If Git for Windows is not installed, Claude Code uses PowerShell as the shell tool instead. WSL setups do not need Git for Windows.
>
> > [!NOTE]
> >
> > Native installations automatically update in the background to keep you on the latest version.

> [tab] Homebrew
>
> ```bash theme={null}
> brew install --cask claude-code
> ```
>
> Homebrew offers two casks. `claude-code` tracks the stable release channel, which is typically about a week behind and skips releases with major regressions. `claude-code@latest` tracks the latest channel and receives new versions as soon as they ship.
>
> > [!NOTE]
> >
> > Homebrew installations do not auto-update. Run `brew upgrade claude-code` or `brew upgrade claude-code@latest`, depending on which cask you installed, to get the latest features and security fixes.

> [tab] WinGet
>
> ```powershell theme={null}
> winget install Anthropic.ClaudeCode
> ```
>
> > [!NOTE]
> >
> > WinGet installations do not auto-update. Run `winget upgrade Anthropic.ClaudeCode` periodically to get the latest features and security fixes.

You can also install with [apt, dnf, or apk](/docs/en/setup#install-with-linux-package-managers) on Debian, Fedora, RHEL, and Alpine.

To confirm the installation worked, run:

```bash theme={null}
claude --version
```

The command prints a version number followed by `(Claude Code)`.

## Step 2: Start your first session

Open your terminal in any project directory and start Claude Code:

```bash theme={null}
cd /path/to/your/project
claude
```

Replace `/path/to/your/project` with the path to the project you want to work on.

Claude Code prompts you to log in on first use. For Claude subscription or Console accounts, follow the prompts to complete authentication in your browser. If you've set the `ANTHROPIC_API_KEY` environment variable and you approve the key when Claude Code asks whether to use it, Claude Code skips the login prompt.

You can log in using any of these account types:

* [Claude Pro, Max, Ultra, Team, or Enterprise](https://claude.com/pricing?utm_source=claude_code\&utm_medium=docs\&utm_content=quickstart_login) (recommended)
* [Claude Console](https://platform.claude.com/) (API access with pre-paid credits)
* [Amazon Bedrock, Google Cloud's Agent Platform, or Microsoft Foundry](/docs/en/third-party-integrations) (enterprise cloud providers)
* A self-hosted [Claude apps gateway](/docs/en/claude-apps-gateway), if your organization runs one: your admin pre-configures the gateway URL, and `/login` opens directly on the **Cloud gateway** screen for you to sign in with corporate SSO

Claude Code stores your login. Learn more in [Credential Management](/docs/en/authentication#credential-management).

The Claude Code prompt appears with the version, current model, and working directory shown above it. Type `/help` for available commands or `/resume` to continue a previous conversation. To switch accounts later or re-authenticate, type `/login` inside the running session.

## Step 3: Ask your first question

Try one of these commands:

```text wrap theme={null}
what does this project do?
```

Claude will analyze your files and provide a summary. You can also ask more specific questions:

```text wrap theme={null}
what technologies does this project use?
```

```text wrap theme={null}
where is the main entry point?
```

```text wrap theme={null}
explain the folder structure
```

You can also ask Claude about its own capabilities:

```text wrap theme={null}
what can Claude Code do?
```

```text wrap theme={null}
how do I create custom skills in Claude Code?
```

```text wrap theme={null}
can Claude Code work with Docker?
```

> [!NOTE]
>
> Claude Code reads your project files as needed. You don't have to manually add context.

## Step 4: Make your first code change

Try a small task:

```text wrap theme={null}
add a hello world function to the main file
```

Claude Code finds the appropriate file and shows you the change. If it asks before making the change, select **Yes** to approve.

The session's [permission mode](/docs/en/permission-modes) sets which actions Claude can take without asking you first. Press `Shift+Tab` at any time to switch the permission mode of the session you're in.

## Step 5: Use Git with Claude Code

Claude Code makes Git operations conversational:

```text wrap theme={null}
what files have I changed?
```

```text wrap theme={null}
commit my changes with a descriptive message
```

You can also prompt for more complex Git operations:

```text wrap theme={null}
create a new branch called feature/quickstart
```

```text wrap theme={null}
show me the last 5 commits
```

```text wrap theme={null}
help me resolve merge conflicts
```

## Step 6: Fix a bug or add a feature

Describe what you want in natural language:

```text wrap theme={null}
add input validation to the user registration form
```

Or fix existing issues:

```text wrap theme={null}
there's a bug where users can submit empty forms - fix it
```

## Step 7: Test out other common workflows

Try a few more prompts. You can ask Claude to refactor code, write tests, update documentation, or review your changes:

```text wrap theme={null}
refactor the authentication module to use async/await instead of callbacks
```

```text wrap theme={null}
write unit tests for the calculator functions
```

```text wrap theme={null}
update the README with installation instructions
```

```text wrap theme={null}
review my changes and suggest improvements
```

> [!TIP]
>
> Talk to Claude like you would a helpful colleague. Describe what you want to achieve, and it will help you get there.

## Essential commands

Here are the most important commands for daily use, grouped by where you run them.

### Shell commands

Run these from your terminal to start or resume Claude Code.

| Command | What it does | Example |
| - | - | - |
| `claude` | Start interactive mode | `claude` |
| `claude "task"` | Start interactive mode with an initial prompt | `claude "fix the build error"` |
| `claude -p "query"` | Run one-off query, then exit | `claude -p "explain this function"` |
| `claude -c` | Continue most recent conversation in current directory | `claude -c` |
| `claude -r` | Resume a previous conversation | `claude -r` |

See the [CLI reference](/docs/en/cli-reference) for the complete list of shell commands.

### Session commands

Run these inside Claude Code after it starts.

| Command | What it does | Example |
| - | - | - |
| `/clear` | Start a new conversation. Resume the previous one with `/resume`. | `/clear` |
| `/help` | Show available commands | `/help` |
| `/exit` or Ctrl+D twice | Exit Claude Code | `/exit` |

See the [commands reference](/docs/en/commands) for the complete list of session commands.

## Pro tips for beginners

For more, see [best practices](/docs/en/best-practices) and [common workflows](/docs/en/common-workflows).

> [accordion] Be specific with your requests
>
> Instead of: "fix the bug"
>
> Try: "fix the login bug where users see a blank screen after entering wrong credentials"

> [accordion] Use step-by-step instructions
>
> Break complex tasks into steps:
>
> ```text wrap theme={null}
> 1. create a new database table for user profiles
> 2. create an API endpoint to get and update user profiles
> 3. build a webpage that allows users to see and edit their information
> ```

> [accordion] Let Claude explore first
>
> Before making changes, let Claude understand your code:
>
> ```text wrap theme={null}
> analyze the database schema
> ```
>
> ```text wrap theme={null}
> build a dashboard showing products that are most frequently returned by our UK customers
> ```

> [accordion] Save time with shortcuts
>
> * Type `/` to see the commands and skills available to you
> * Use Tab for command completion
> * Press ↑ for command history
> * Press `Shift+Tab` to cycle permission modes

## What's next?

Now that you've learned the basics, explore more advanced features:

* [How Claude Code works](/docs/en/how-claude-code-works): understand the agentic loop, built-in tools, and how Claude Code interacts with your project
* [Best practices](/docs/en/best-practices): get better results with effective prompting and project setup
* [Common workflows](/docs/en/common-workflows): step-by-step guides for common tasks
* [Extend Claude Code](/docs/en/features-overview): customize with CLAUDE.md, skills, hooks, MCP, and more

See [advanced setup](/docs/en/setup) for installation options, manual updates, or uninstallation instructions.

## Getting help

* **In Claude Code**: type `/help` or ask a "how do I" question
* **Documentation**: browse the other guides on this site
* **Courses**: take [Claude Code 101](https://academy.claude.com/courses/claude-code-101) and other free self-paced courses on [Claude Academy](https://academy.claude.com/)
* **Community**: join the [Discord server](https://www.anthropic.com/discord) for tips and support