# Continue local sessions from any device with Remote Control
Source: https://code.claude.com/docs/en/remote-control

Continue a local Claude Code session from your phone, tablet, or any browser using Remote Control. Works with claude.ai/code and the Claude mobile app.

Remote Control connects [claude.ai/code](https://claude.ai/code) or the Claude app for [iOS](https://apps.apple.com/us/app/claude-by-anthropic/id6473753684) and [Android](https://play.google.com/store/apps/details?id=com.anthropic.claude) to a Claude Code session running on your machine. Start a task at your desk, then pick it up from your phone on the couch or a browser on another computer.

When you start a Remote Control session on your machine, Claude keeps running locally the entire time, so your code execution and filesystem access stay on your machine. With Remote Control you can:

* **Use your full local environment remotely**: your filesystem, [MCP servers](/docs/en/mcp), tools, and project configuration all stay available. At claude.ai/code, typing `@` autocompletes file paths from your local project.
* **Work from both surfaces at once**: the conversation and the progress of [subagents](/docs/en/sub-agents) and [dynamic workflows](/docs/en/workflows) stay in sync across all connected devices, so you can send messages from your terminal, browser, and phone interchangeably.
* **Send images and files from your phone or browser**: attach a photo or file in the Claude app or at claude.ai/code, with or without a caption. Claude sees attached photos directly as part of your message. Claude Code downloads other files to your machine and passes them to Claude as `@` file references.
* **Survive interruptions**: if your laptop sleeps or your network drops, Claude Code reconnects automatically when your machine comes back online, except in the cases under [Limitations](#limitations).

Unlike [cloud sessions](/docs/en/claude-code-on-the-web), which run on cloud infrastructure, Remote Control sessions run directly on your machine and interact with your local filesystem. The web and mobile interfaces are a window into that local session, so your computer has to stay on and the `claude` process has to keep running.

> [!NOTE]
>
> Remote Control is a Claude Code feature. For conversations in other Claude products, see the [Claude Help Center](https://support.claude.com).

## Requirements

Before using Remote Control, confirm that your environment meets these conditions:

* **Subscription**: available on Pro, Max, Ultra, Team, and Enterprise plans. API keys are not supported. On Team and Enterprise, an Owner must first enable the Remote Control toggle in [Claude Code admin settings](https://claude.ai/admin-settings/claude-code).
* **Custom roles**: if your Enterprise organization manages your access with [custom roles](https://support.claude.com/en/articles/13930452), your roles must give you both the cloud sessions permission and the **Claude Code remote control** permission. If either is missing, `/remote-control` shows [`Remote Control is disabled by your organization's policy`](#remote-control-is-disabled-by-your-organizations-policy). Ask an Owner to check your roles and add what's missing at [**Organization settings > Roles**](https://claude.ai/admin-settings/roles).
* **Authentication**: run `claude` and use `/login` to sign in through claude.ai if you haven't already. Without an eligible login, `claude remote-control` exits with an error, while `claude --remote-control` starts an interactive session with Remote Control off.
* **API endpoint**: not available in any of these configurations:
  * You use Amazon Bedrock, Google Cloud's Agent Platform, or Microsoft Foundry.
  * You point [`ANTHROPIC_BASE_URL`](/docs/en/env-vars) at a host other than `api.anthropic.com`, such as an [LLM gateway](/docs/en/llm-gateway) or proxy. Unset the variable to use Remote Control.
  * You sign in through an enterprise [Claude apps gateway](/docs/en/claude-apps-gateway).
* **Feature-flag evaluation**: if you set an [environment variable that turns off feature-flag evaluation](/docs/en/env-vars#features-that-need-feature-flag-fetching), whether Remote Control is available depends on which one:
  * If you set `CLAUDE_CODE_DISABLE_NONESSENTIAL_TRAFFIC` or [`CLAUDE_CODE_DISABLE_FEATURE_FLAGS`](/docs/en/env-vars#variables), Remote Control is unavailable. Unset the variable wherever it's set, in your shell environment or in the `env` block of a [`settings.json` file](/docs/en/settings-reference#all-settings), to use Remote Control.
  * If you set only `DISABLE_TELEMETRY` or `DO_NOT_TRACK`, Remote Control stays available unless your organization requires [Trusted Devices](#trusted-devices). If it does, unset the variable to use Remote Control. Using Remote Control with either variable set requires Claude Code v2.1.283 or later, or v2.1.304 or later in the Claude Desktop app.
* **Workspace trust**: in a directory you haven't trusted yet, `claude remote-control` prints what trusting it turns on and asks `Trust <directory>? [y/N]` before it starts. Answering `y` saves the choice, except in your home directory. When its standard input or output isn't a terminal, the command can't ask and exits with a [`Workspace not trusted`](/docs/en/errors#workspace-not-trusted-when-starting-remote-control) error.

## Start a Remote Control session

You can start a Remote Control session from the CLI, the [Claude Desktop app](/docs/en/desktop), or the VS Code extension. The CLI offers three invocation modes; the Desktop app and VS Code use the `/remote-control` command.

> [tab] Server mode
>
> In your project directory, run:
>
> ```bash theme={null}
> claude remote-control
> ```
>
> `claude rc` is an alias for this command.
>
> Until you accept Remote Control's one-time confirmation, `claude remote-control` explains what it does and asks `Enable Remote Control? (y/n)` before starting the server. Answer `y` to accept and start the server. If you decline, Claude Code exits without starting the server and asks again the next time you run the command.
>
> The process stays running in your terminal in server mode, waiting for remote connections. It displays a URL you can use to [connect from another device](#connect-from-another-device), and you can press spacebar to show a QR code for quick access from your phone. While a remote session is active, the terminal shows connection status and tool activity.
>
> Pass any of these flags after `remote-control`:
>
> | Flag | Description |
> | - | - |
> | `--name "My Project"` | Set a custom session title visible in the session list at claude.ai/code. |
> | `--remote-control-session-name-prefix <prefix>` | Prefix for auto-generated session names when no explicit name is set. Defaults to your machine's hostname, producing names like `myhost-graceful-unicorn`. Set `CLAUDE_REMOTE_CONTROL_SESSION_NAME_PREFIX` for the same effect. |
> | `-c`, `--continue` | Bring back the session that the last server in this directory started with, instead of creating a new one. See [Resume sessions after stopping the server](#resume-sessions-after-stopping-the-server). Can't be combined with `--session-id`, `--spawn`, `--capacity`, or `--create-session-in-dir`. Requires Claude Code v2.1.200 or later. |
> | `--session-id <id>` | Bring back one session by its ID. See [Resume sessions after stopping the server](#resume-sessions-after-stopping-the-server). Can't be combined with `--continue`, `--spawn`, `--capacity`, or `--create-session-in-dir`. Requires Claude Code v2.1.200 or later. |
> | `--spawn <mode>` | How the server creates sessions. • `same-dir` (default when no mode is saved): sessions share one copy of your files, so their edits can conflict. • `worktree`: each on-demand session gets its own [git worktree](/docs/en/worktrees). Requires a git repository or a [`WorktreeCreate` hook](/docs/en/hooks#worktreecreate). • `session`: single-session mode. Serves exactly one session and rejects additional connections. Set at startup only. To save a default, see [Set the default spawn mode](#set-the-default-spawn-mode-for-a-project). |
> | `--capacity <N>` | Maximum number of concurrent sessions. Default is 32. Cannot be used with `--spawn=session`. |
> | `--[no-]create-session-in-dir` | Pre-create one session in the current directory when the server starts, so you have somewhere to type immediately. In `worktree` mode this session stays in the current directory while on-demand sessions get isolated worktrees. On by default. If you pass `--no-create-session-in-dir` to start with none, Claude Code archives the server's sessions when you stop it, so there's nothing to [resume](#resume-sessions-after-stopping-the-server). |
> | `--permission-mode <mode>` | Set the starting [permission mode](/docs/en/permission-modes), such as `acceptEdits`. Accepts `manual` as an alias for `default`; an unrecognized mode stops the server at startup and lists the valid modes. To set a project thread's permission mode, see [Run a thread on your own computer](/docs/en/claude-projects#run-a-thread-on-your-own-computer). |
> | `--settings <file>` | Apply a JSON settings file to the server's sessions, at the same [precedence](/docs/en/settings#settings-precedence) as `claude --settings`. Give a file path, not a JSON string. Requires Claude Code v2.1.321 or later. |
> | `--chrome` / `--no-chrome` | Turn [Chrome integration](/docs/en/chrome) on or off in the sessions the server creates, so Claude can use Chrome on your machine while you work from another device. Without either flag, the session the server pre-creates and any session you start yourself from claude.ai/code or the Claude app begin with Chrome off, even if you [enabled Chrome by default](/docs/en/chrome#enable-chrome-by-default). A session the server starts for one of your [project](/docs/en/claude-projects) threads follows that setting instead, except in `bypassPermissions` mode. Requires Claude Code v2.1.273 or later. |
> | `-d`, `--debug[=<filter>]` | Turn on debug logging for the server, optionally filtered by category. Pass a filter only in the `=` form, such as `--debug=bridge:api,bridge:work`. Requires Claude Code v2.1.282 or later. |
> | `--debug-file <path>` | Write debug logs to the given file. |
> | `--verbose` | Show detailed connection and session logs. |
> | `--sandbox`, `--no-sandbox` | Removed in v2.1.300. If you pass either flag, the server [exits with an error](/docs/en/errors#sandbox-is-not-supported-by-claude-remote-control) instead of starting. |
>
> If you pass a global `claude` flag before `remote-control`, or a wrapper script adds one, Claude Code doesn't carry the flag over to the sessions the server creates. The server still starts with some flags, such as `--verbose` or `--model`. With any other flag, the server [doesn't start](/docs/en/errors#not-carried-over-to-the-sessions-remote-control-starts). To pass a settings file, put `--settings` after `remote-control`.
>
> To sandbox the sessions the server starts, turn on [sandboxing](/docs/en/sandboxing) in a settings file.
>
> To print the `remote-control` flags in your terminal, run `claude remote-control --help`. Before v2.1.302, without an eligible sign-in the command returned one of the errors under [Troubleshooting](#troubleshooting) instead.

> [tab] Interactive session
>
> To start a normal interactive Claude Code session with Remote Control enabled, use the `--remote-control` flag (or `--rc`):
>
> ```bash theme={null}
> claude --remote-control
> ```
>
> Optionally pass a name for the session:
>
> ```bash theme={null}
> claude --remote-control "My Project"
> ```
>
> You can type messages locally while the session is also available remotely.

> [tab] From an existing session
>
> If you're already in a Claude Code session and want to continue it remotely, use the `/remote-control` (or `/rc`) command:
>
> ```text theme={null}
> /remote-control
> ```
>
> Pass a name as an argument to set a custom session title:
>
> ```text theme={null}
> /remote-control My Project
> ```
>
> This starts a Remote Control session that carries over your current conversation history.
>
> Until you accept Remote Control's one-time confirmation, a dialog appears before `/remote-control` connects. Select **Enable Remote Control** to accept and connect. If you select **Never mind** or press Esc, Claude Code doesn't connect and asks again the next time you run `/remote-control`.
>
> The `--verbose` flag is not available with this command.

> [tab] VS Code
>
> In the [Claude Code VS Code extension](/docs/en/vs-code), type `/remote-control` or `/rc` in the prompt box.
>
> ```text theme={null}
> /remote-control
> ```
>
> While Remote Control is on, Claude Code shows a **Remote Control** indicator in the prompt box footer. Once the session connects, click the indicator to go directly to the session, or find it in the session list at [claude.ai/code](https://claude.ai/code). Claude Code also posts the session URL in the conversation. To disconnect, run `/remote-control` again.
>
> Unlike the CLI, the VS Code command does not accept a name argument or display a QR code. The session title is derived from your conversation history or first prompt.

> [tab] Desktop app
>
> In a local session or an [SSH session](/docs/en/desktop-ssh#continue-an-ssh-session-from-your-phone-or-browser) in the [Claude Desktop app's](/docs/en/desktop) Code tab, type `/remote-control` or `/rc` in the prompt box.
>
> ```text theme={null}
> /remote-control
> ```
>
> Once the session connects, find it in the session list at [claude.ai/code](https://claude.ai/code). To disconnect, run `/remote-control` again.
>
> To turn Remote Control on for every session by default instead, see [Enable Remote Control for all sessions](#enable-remote-control-for-all-sessions).

### Check connection status

While Remote Control is connected, an interactive terminal session shows an `/rc` indicator that links to the session on claude.ai. Look for it in the footer. In [fullscreen rendering](/docs/en/fullscreen), scroll to the top of the conversation to find it. The indicator is hidden when the terminal is too narrow to fit it.

To see the session URL and a QR code for [connecting from another device](#connect-from-another-device), run `/remote-control` again to open the status panel. The panel also lets you disconnect Remote Control while your local session keeps running.

If the connection fails in an interactive session, the indicator changes to show the failure, and Claude Code shows the reason in a notification and adds it to the conversation. Run `/remote-control` to reconnect, unless the reason says the session changed somewhere else:

* **Another connection took over this session**: another device or Claude Code session has it now. Run `/remote-control` only if you want to take it back.
* **This session was ended or archived from another device or app**: run `/remote-control` only if you want the session back. Claude Code reopens an archived session.
* **The server no longer reports this session**: it may have been deleted from another device or app.

If `/remote-control` opens a dialog that says `Remote Control isn't connected.`, follow the step the dialog gives, such as running `/login` or selecting **Continue** and trying again.

### Start a new session from your phone or browser

To start a session on your computer from your phone or browser, first make a folder on that computer available:

* **Desktop app**: set the [Remote Control dropdown](/docs/en/desktop#choose-what-remote-control-does) to **Continue and start new sessions** or **Only start new sessions**. If you don't see the dropdown, use the terminal. If your folder isn't in the **Folders** list in Desktop's settings and you [trust it](/docs/en/permissions#project-allow-rules-and-workspace-trust), add the folder to the list. When you add a folder, Desktop marks it as trusted. Leave the app open.
* **Terminal**: run `claude remote-control` in the folder and leave it running.

With the computer awake, pick the folder on your other device and send your first message:

* **At [claude.ai/code](https://claude.ai/code)**: open the [environment selector](/docs/en/cloud-environments#configure-your-environment) and select your computer or folder under **Remote Control**, or your computer under **Other machines**. If you selected a computer, click the folder shown beside the selector to choose a different folder.
* **In the Claude app**: open the **Code** tab, tap your computer in the **Devices** list, and choose the folder.

### Connect from another device

Once a Remote Control session is active, you have a few ways to connect from another device:

* **Open the URL Claude Code displays** in any browser to go to [claude.ai/code](https://claude.ai/code).
* **Scan the QR code** shown alongside the URL to open it in the Claude app. With `claude remote-control`, press spacebar to toggle the QR code display.
* **Open [claude.ai/code](https://claude.ai/code) or the Claude app** and find the session by name in the session list. In the Claude mobile app, open the [Code tab](/docs/en/mobile#get-the-app) to reach the session list.

When you connect, the device shows any subagents and workflows the session already has running in the background. Stop one of them from the device, and Claude Code stops that task on your machine.

The remote session title is chosen in this order:

1. The name you passed to `--name`, `--remote-control`, or `/remote-control`
2. The title you set with `/rename`
3. The last meaningful message in existing conversation history
4. An auto-generated name like `myhost-graceful-unicorn`, where `myhost` is your machine's hostname or the prefix you set with `--remote-control-session-name-prefix`

If you didn't set an explicit name, Claude Code updates the title to reflect your prompt once you send one. When you rename a session from claude.ai or the Claude app, Claude Code also updates the local title shown in `claude --resume`.

If you don't have the Claude app yet, run `/mobile` inside Claude Code to show a QR code for [claude.ai/mobile](https://claude.ai/mobile), which opens the right app store for your phone.

### What connected devices see

A connected device shows the conversation in your terminal as it happens. These cases go beyond ordinary messages:

* **Compaction and `/clear`**: while Claude Code [compacts the conversation](/docs/en/context-window#what-survives-compaction), connected devices show the progress and then where the conversation was compacted. When you run `/clear`, the conversation resets on connected devices too.
* **Disconnecting after `/resume` or `/teleport`**: if the connected session has a [share link](/docs/en/share-sessions), or Claude Code can't check for one, Remote Control disconnects when either command opens another conversation. People with the link would otherwise see that conversation. To connect the new conversation, run `/remote-control` in your terminal. The share link check requires Claude Code v2.1.324 or later.
* **Switching conversations with `/resume`**: the connected device doesn't receive the switched-to conversation's title or earlier history, but new messages in both directions go to and from whichever conversation is open in your terminal. To work on the original conversation from the device again, run `/resume` in your terminal and switch back to it.
* **Pulling a session with `/teleport`**: when you pull a [cloud session](/docs/en/claude-code-on-the-web#from-cloud-to-terminal) into your terminal with `/teleport`, the connected device doesn't receive the pulled conversation's earlier history. New messages in both directions go to and from the pulled conversation, which is now the one open in your terminal.
* **Messages from your other sessions**: with [cross-session messaging](/docs/en/cross-session-messaging), the same connection carries messages between your own sessions on different machines.
* **Diff of your changes**: when the session's directory is in a git repository, a connected device's diff pane shows your changes. On a branch that split from the repository's default branch and has commits ahead of it, the pane shows the changes since the split, including your uncommitted edits.

  If the repository has a remote named `origin` and you're on the default branch or a branch that isn't ahead of it, the diff pane shows only your uncommitted changes.
* **Model**: when you pick a [model](/docs/en/model-config) from a connected device, Claude Code runs the session on that model. Requires Claude Code v2.1.238 or later. A model you pick from the device's model control applies to the current session only. When you send `/model <name>` from the device to an interactive session, Claude Code also sets your default for new sessions.
* **Effort level**: when you set the [effort level](/docs/en/model-config#adjust-effort-level) from a connected device, with `/effort` or the device's effort control, Claude Code applies it to the session on your machine. If you pinned a level with `CLAUDE_CODE_EFFORT_LEVEL`, the session keeps that level. Picking a level from the effort control requires Claude Code v2.1.234 or later on your machine.
* **Reconnecting after a connection failure**: run `/remote-control` to reconnect. If compaction rewrote the conversation or you switched conversations with `/resume` in the meantime, Claude Code archives the server session it was using. You can still find that session among your [archived sessions](/docs/en/claude-code-on-the-web#find-an-archived-session) at claude.ai/code.

### Fork a session from your browser

To try a different direction without interrupting a session, open it at [claude.ai/code](https://claude.ai/code) and select **Fork** in the session's menu, or fork from an earlier message in the transcript. The fork opens as a new session in your session list and continues the conversation from that point while the original keeps running. Forking requires Claude Code v2.1.277 or later on your machine.

Forking fails in some sessions, for example:

* A `claude remote-control` server started with `--spawn session` has room only for its one session, so it can't run a fork.
* Claude Code declines to fork a session hosted by the VS Code extension or another app built on the [Agent SDK](/docs/en/agent-sdk/overview).
* If Claude Code declines to fork a busy session, fork again when it's idle.

### Enable Remote Control for all sessions

To auto-connect every interactive session to Remote Control, run `/config` inside Claude Code and set the **Enable Remote Control for all sessions** option to one of three values:

* **`on`**: connect automatically when an interactive session starts.
* **`off`**: turn auto-connect off in your user settings.
* **`default`**: clear your choice and follow your organization's admin default if one is set, otherwise Claude Code's own default. When the default that applies to you is on, Claude Code asks you in a terminal session before it turns auto-connect on. If you set `DISABLE_TELEMETRY` or `DO_NOT_TRACK`, see [Auto-connect with `DISABLE_TELEMETRY` or `DO_NOT_TRACK` set](#auto-connect-with-disable-telemetry-or-do-not-track).

The VS Code extension and the Desktop app also have an auto-connect setting:

* **VS Code extension**: **Enable Remote Control for all sessions** in the [command menu's](/docs/en/vs-code-settings#command-menu) Settings section.
* **Desktop app**: see [Control which sessions appear on your other devices](/docs/en/desktop#control-which-sessions-appear-on-your-other-devices).

To turn auto-connect on from settings instead, set [`remoteControlAtStartup`](/docs/en/settings-reference#remotecontrolatstartup) to `true`. For terminal sessions, the result depends on where you set the key:

* **User settings** (`~/.claude/settings.json`): auto-connect turns on unless a [higher-precedence source](/docs/en/settings#settings-precedence) sets `false`.
* **[MDM policy or managed settings file that Claude Code applies](/docs/en/managed-settings#how-claude-code-combines-managed-sources)**: auto-connect turns on, even for developers who chose `off`.
* **[Server-managed settings](/docs/en/server-managed-settings)**: if an administrator sets `true` only in these settings, developers who chose `off` keep auto-connect off. Before it turns auto-connect on, Claude Code asks developers who haven't chosen `on` or `off`. Requires Claude Code v2.1.339 or later.
* **Project or local settings** (`.claude/settings.json`, `.claude/settings.local.json`): Claude Code ignores a `true`, so you can't use a checked-in file to turn on Remote Control for everyone who opens the repository. It honors a `false` and turns auto-connect off for that repository, even over a managed `true`.

Auto-connect signs in with your own claude.ai account, so a session it starts appears only in your own account's Claude apps and grants no one else access.

#### Auto-connect with `DISABLE_TELEMETRY` or `DO_NOT_TRACK` set

With only `DISABLE_TELEMETRY` or `DO_NOT_TRACK` set, your sessions don't auto-connect through your organization's admin default or Claude Code's own default. If something else makes Remote Control unavailable for you, such as [`CLAUDE_CODE_DISABLE_FEATURE_FLAGS`](/docs/en/env-vars#variables) or an LLM gateway, start with [Requirements](#requirements) instead.

Before you turn auto-connect on with only `DISABLE_TELEMETRY` or `DO_NOT_TRACK` set, confirm that your Claude Code version meets the [requirement for these variables](#requirements). Then check whether your organization requires [Trusted Devices](#trusted-devices):

* **Not required**: turn on **Enable Remote Control for all sessions** in `/config`.
* **Required**: Remote Control isn't available while `DISABLE_TELEMETRY` or `DO_NOT_TRACK` is set. Unset whichever of the two variables you set. If your sessions still don't auto-connect, turn on **Enable Remote Control for all sessions** in `/config`.

### Resume sessions after stopping the server

When you stop `claude remote-control` with Ctrl+C, the sessions it was serving stop responding from your phone or browser. As long as you weren't running another `claude remote-control` in the same directory and didn't start this one with `--no-create-session-in-dir`, Claude Code doesn't archive them. To bring them back, run one of these commands in the same directory:

* **`claude remote-control`**: serves your sessions again if you run it within 30 days of stopping the server, or within your [`cleanupPeriodDays`](/docs/en/settings-reference#cleanupperioddays) setting if that's shorter. If you first ran the server in this directory before Claude Code v2.1.323, the limit can still be about four hours. Once the server is running again, reconnect each session that shows as offline by opening it and sending a message.
* **`claude remote-control --continue`**: brings back only the session the server started with, and exits when that session ends. If this directory has no record, Claude Code uses the newest one from this repository's other git worktrees. You can use `--continue` for about four hours after the server stops.
* **`claude remote-control --session-id <id>`**: brings back only the session whose ID you pass, and exits when that session ends. The ID is the part of the session's URL at claude.ai/code between `/code/` and any `?`.

If you archived a session in the meantime, `--continue` and `--session-id` unarchive it on Claude Code v2.1.228 or later.

To bring back a session you left connected with `claude --remote-control` or `/remote-control`, resume the conversation where you started it:

* **Desktop app or VS Code**: if Remote Control is off after you resume, run `/remote-control` to reattach the conversation to its existing claude.ai session.
* **Terminal**: run `claude --continue` or `claude --resume`. For the permission mode that the resumed conversation starts in, see [permission mode on resume](/docs/en/sessions#permission-mode-on-resume). If Remote Control doesn't reconnect, see [Couldn't reconnect to your Remote Control session](#couldnt-reconnect-to-your-remote-control-session).

If you resume the conversation in a second terminal while the first still has Remote Control on, you see a `Remote Control not started here` notice. Run `/remote-control` in the second terminal to move Remote Control to it.

### Set the default spawn mode for a project

If `claude remote-control` prints a `Spawn mode` line with `saved for this folder` at startup, the server is starting in a spawn mode saved earlier for this project.

The saved mode comes from a choice you made in your own terminal. If `claude remote-control` asked `Spawn mode for this project:` there, Claude Code kept what you answered: `1` for `same-dir` or `2` for `worktree`. If you pressed `w` while it ran, Claude Code kept the mode you switched to, even on a run you started with `--spawn same-dir` or `--spawn worktree`.

* While the server runs in `same-dir` or `worktree` mode, press `w` in the server's terminal to switch to the other one. Switching requires a git repository or a `WorktreeCreate` hook.
* To use a different mode for one run, pass `--spawn <mode>`.

## Connection and security

Your local Claude Code session makes outbound HTTPS requests only and never opens inbound ports on your machine. When you start Remote Control, it registers with the Anthropic API and polls for work. When you connect from another device, the server routes messages between the web or mobile client and your local session over a streaming connection.

Messages on that connection travel through the Anthropic API over TLS, the same transport security as any Claude Code session. The connection uses multiple short-lived credentials, each scoped to a single purpose and expiring independently.

While Remote Control is connected, the session transcript, including your messages, Claude's responses, and tool activity, is stored on Anthropic servers. The stored transcript keeps the conversation in sync across your devices and lets the session reconnect after a network drop. Execution and filesystem access stay on your machine, and stored transcripts are retained under the [Data usage](/docs/en/data-usage) policy.

### Remote Control availability

Organizations with [Zero Data Retention](/docs/en/zero-data-retention) enabled can't enable Remote Control. Organizations with the [HIPAA configuration](/docs/en/hipaa-setup) applied can enable it once they have the [unified HIPAA configuration](/docs/en/hipaa-setup#cloud-sessions-and-remote-control-under-the-hipaa-configuration). To turn Remote Control off, use the [`disableRemoteControl`](/docs/en/settings-reference#disableremotecontrol) setting.

## Trusted Devices

> [!NOTE]
>
> Trusted Devices is available on Pro, Max, Ultra, Team, and Enterprise plans and is off by default. On Team and Enterprise plans, an Owner turns it on for the organization. On Pro, Max, and Ultra plans, you turn on **Require trusted devices** yourself in your settings, on the Cowork or Account page.

Trusted Devices requires a verified device before you can view or steer Remote Control sessions from claude.ai, the Claude mobile apps, or Claude Desktop. The requirement applies to each member of your organization, or you alone on a Pro, Max, or Ultra plan.

When the setting is on, interacting with a Remote Control session requires both of the following:

* **An enrolled device**: each browser, phone, or desktop app a member uses for Remote Control enrolls its own credential.
* **A recent sign-in**: the member's sign-in must be no more than 18 hours old, unless claude.ai accepts a [device-bound sign-in](#device-bound-sign-ins). To refresh their sign-in, members can sign in again or confirm presence with Face ID, Touch ID, Windows Hello, or a passkey. To confirm in a browser or the desktop app, they need a [passkey on their account](https://claude.ai/settings/account#passkey) that works on that device.

Biometric checks run on the device through the operating system or browser, the same mechanism as passkey sign-in. Anthropic never receives or stores fingerprints, face data, or any other biometric information. Only the device's public key and basic metadata such as display name, platform, and enrollment time are stored.

The setting applies to Remote Control in Claude Code and to Computer access in [Cowork](https://claude.com/docs/cowork/overview). This page covers the Claude Code side. Regular Claude chat, Claude Code in the terminal, and API usage are unaffected.

### Enable Trusted Devices for a Team or Enterprise organization

An Owner can require trusted devices for every member of a Team or Enterprise organization with the **Require trusted devices** toggle. Before you turn it on, tell members how it affects their Remote Control sessions:

* **New sessions**: members need an [enrolled browser, phone, or desktop app](#what-members-see) to connect to a session that starts after the toggle is on.
* **Running sessions**: sessions that were already running aren't fully protected, and they can disconnect from Remote Control. Members who see the `Trusted devices now required` message [start a new Remote Control session](#trusted-devices-now-required).

After you tell members, go to [**Organization settings > Capabilities > Remote sessions**](https://claude.ai/admin-settings/capabilities) and turn on the **Require trusted devices** toggle.

### What members see

If claude.ai accepts a browser's [device-bound sign-in](#device-bound-sign-ins), the member might not be prompted in that browser.

* **First use on each device**: the member might be prompted to sign in again through your normal flow, including SSO if configured. That sign-in enrolls the device.
* **Day to day**: members with an enrolled device and a recent sign-in see no verification prompts. When the sign-in ages past 18 hours, the next Remote Control interaction shows a single Face ID, Touch ID, Windows Hello, or passkey prompt. In a browser or the desktop app, members without a passkey that works there sign in again instead. On a phone, members without biometrics also sign in again.
* **No platform authenticator**: in Claude Desktop, members without Face ID, Touch ID, or Windows Hello sign in again when prompted. In a browser, they can sign in again or use a hardware security key they already [added as a passkey](https://claude.ai/settings/account#passkey).
* **Enrollment without asking**: Claude Desktop and the mobile apps can enroll the device when the member signs in. A browser can enroll when the member opens a Remote Control session within minutes of signing in.
* **Enrollment email**: when a device enrolls, the member gets an email with the subject `Security alert: new trusted device added to your Claude account`. If the sign-in wasn't theirs, they should [revoke the device](#revoke-a-lost-or-stolen-device). Some browsers with a [device-bound sign-in](#device-bound-sign-ins) don't trigger the email.
* **In the terminal**: the machine running Claude Code receives its own credential automatically when the developer signs in to the CLI.

### Device-bound sign-ins

Some browsers, such as Chrome, can tie a sign-in to a key stored on the computer, using Device Bound Session Credentials (DBSC). If claude.ai accepts that key for Trusted Devices, the member might not be prompted to sign in or enroll while the browser keeps proving it has the key:

* **Recent sign-in**: the member can keep working past 18 hours without confirming presence. The key doesn't show who is using the computer.
* **Enrollment**: the browser can enroll in the background for that sign-in. A browser enrolled this way might not appear in the member's [**Trusted devices** list](#manage-enrolled-devices) or trigger an enrollment email.

To end access for a browser enrolled in the background, the member logs it out from the **Where you're logged in** list in [account settings](https://claude.ai/settings/account).

### Manage enrolled devices

Members can review and revoke their own devices from account settings.

Open [claude.ai/settings/account](https://claude.ai/settings/account#trusted-devices) and find the **Trusted devices** section to see enrolled devices with their name, platform, and enrollment date. Removing a device revokes its credential immediately, and the device can re-enroll later. Credentials also expire on their own if not renewed, so an unused device drops off the trusted list automatically.

#### Revoke a lost or stolen device

For a lost or stolen device, the member selects **Log out of all devices** in [account settings](https://claude.ai/settings/account). They then sign in again and remove the device from the **Trusted devices** section if it's still listed.

If the member cannot sign in, an admin can use **Sign out everywhere** in the admin console to revoke every session and enrolled device for that member. The member then re-enrolls the devices they still have.

## Remote Control vs cloud sessions

Remote Control and [cloud sessions](/docs/en/claude-code-on-the-web) both use the claude.ai/code interface. The key difference is where the session runs: Remote Control executes on your machine, so your local MCP servers, tools, and project configuration stay available. A cloud session executes on cloud infrastructure, Anthropic-managed by default.

Use Remote Control when you're in the middle of local work and want to keep going from another device. Use a cloud session when you want to start a task without any local setup, work on a repo you don't have cloned, or run multiple tasks in parallel. A [project](/docs/en/claude-projects) combines the two: its threads run in the cloud, and it uses Remote Control to [run a thread on your computer](/docs/en/claude-projects#run-a-thread-on-your-own-computer) when you ask for one there.

Claude Code offers several ways to work when you're not at your terminal. They differ in what triggers the work, where Claude runs, and how much you need to set up.

| | Trigger | Claude runs on | Setup | Best for |
| :- | :- | :- | :- | :- |
| [Remote Control](/docs/en/remote-control) | Start or drive a session from [claude.ai/code](https://claude.ai/code) or the Claude mobile app | Your machine (CLI, Desktop, or VS Code) | Run [`claude remote-control` or `/remote-control`](/docs/en/remote-control#start-a-remote-control-session) | Steering in-progress work from another device |
| [Channels](/docs/en/channels) | Push events from a chat app like Telegram or Discord, or your own server | Your machine (CLI) | [Install a channel plugin](/docs/en/channels#quickstart) or [build your own](/docs/en/channels-reference) | Reacting to external events like CI failures or chat messages |
| [Self-hosted environments](/docs/en/self-hosted-environments) | Start a [cloud session](/docs/en/claude-code-on-the-web) and pick your organization's environment | Your organization's infrastructure | [Deploy runners](/docs/en/self-hosted-environments-quickstart), on Team and Enterprise plans | Cloud sessions that must run inside your network |
| [SSH sessions](/docs/en/desktop-ssh) | Start a session from the **Code** tab in [Claude Desktop](/docs/en/desktop) and pick your remote machine | A machine that you can log in to with `ssh`, such as a dev box or a cloud VM | [Add an SSH connection](/docs/en/desktop-ssh#connect-to-a-remote-machine-and-start-a-session) | Code on a remote machine, or tasks that [can keep running](/docs/en/desktop-ssh#leave-a-task-running) after you close your laptop |
| [Scheduled tasks](/docs/en/scheduled-tasks) | Set a schedule | [CLI](/docs/en/scheduled-tasks), [Desktop](/docs/en/desktop-scheduled-tasks), or [cloud](/docs/en/routines) | Pick a frequency | Recurring automation like daily reviews |

## Mobile push notifications

When Remote Control is active, Claude can send push notifications to your phone.

A push can arrive when a long-running task finishes or when Claude needs a decision from you. You can also request a push in your prompt, for example `notify me when the tests finish`.

To set up mobile push notifications, keep [feature-flag fetching](/docs/en/env-vars#features-that-need-feature-flag-fetching) on and follow these steps:

1. Download the Claude app for [iOS](https://apps.apple.com/us/app/claude-by-anthropic/id6473753684) or [Android](https://play.google.com/store/apps/details?id=com.anthropic.claude).
2. Sign in with the same account and organization you use for Claude Code in the terminal.
3. Accept the notification permission prompt from the operating system.
4. In your terminal, run `/config` and enable **Push when Claude decides** for proactive notifications, **Push when actions required** for permission prompts and questions, or both.

If notifications don't arrive:

* If `/config` shows **No mobile registered**, open the Claude app on your phone so it can refresh its push token. The warning clears the next time Remote Control connects.
* On iOS, Focus modes and notification summaries can suppress or delay pushes. Check **Settings > Notifications > Claude**.
* On Android, aggressive battery optimization can delay delivery. Exempt the Claude app from battery optimization in system settings.

While you type in the connected terminal, Claude Code skips mobile push notifications. Outside server mode, set the [`CLAUDE_CLIENT_PRESENCE_FILE`](/docs/en/env-vars) variable to a marker file path to skip pushes for permission prompts and questions any time you are at the machine. Configure a screen-lock listener or similar tool to create the file when your screen unlocks and delete it when your screen locks.

## Limitations

* **One remote session per interactive process**: outside of server mode, each Claude Code instance supports one remote session at a time. Use [server mode](#start-a-remote-control-session) to run multiple concurrent sessions from a single process.
* **Local process must keep running**: Remote Control runs as a local process. If you close the terminal, quit the Desktop app or VS Code that runs the session on your machine, or otherwise stop the `claude` process, the session goes offline until you [bring it back](#resume-sessions-after-stopping-the-server). If you run `claude` from a terminal on a remote machine, start it inside `tmux` or `screen` to keep the session running after you disconnect from SSH.
* **Crashed sessions in server mode**: if a session served by `claude remote-control` crashes, send it a message from a connected device. Claude Code serves it again. Requires Claude Code v2.1.238 or later. If you started the server with `--spawn=session`, `--continue`, or `--session-id`, the server exits instead, so [restart it](#resume-sessions-after-stopping-the-server).
* **HTTP 403 refusals on a connected session**: once an interactive session is connected, Claude Code keeps retrying for up to three minutes when something between your machine and Anthropic's servers answers with HTTP 403, as can happen after a VPN or network change. If the refusals last longer, Claude Code disconnects, and the reason names what refused: a network edge, or a proxy, VPN, or firewall on your own network.
* **Extended network outage**: if your machine is awake but can't reach the network, what you do next depends on the mode:
  * **Server mode**: Claude Code gives up after roughly 10 minutes and the `claude remote-control` process exits. To restart the server, see [Resume sessions after stopping the server](#resume-sessions-after-stopping-the-server).
  * **Interactive session**: keep working locally. Until your terminal shows a Remote Control failure, Claude Code keeps retrying and reconnects on its own when the network returns. If your terminal shows a failure, wait until the network is back, then follow [the steps to reconnect after a failure](#session-ended-elsewhere).
* **Attachments that don't download**: if a file you attach from your phone or browser can't be downloaded to your machine, Claude still receives your message and the files that were downloaded. In place of the missing files, Claude Code adds a note such as `[1 of 3 attachments did not arrive]` to the message.
* **Presence heartbeats failing**: if an interactive session disconnects with `could not reach the Remote Control server for about 30 minutes`, run `/remote-control` to reconnect.
* **Forwarded dialogs expire**: Claude Code keeps forwarded permission prompts and `AskUserQuestion` questions open until you answer them. Some other forwarded dialogs, such as the model-choice prompt shown after a safety refusal, close after five minutes by default, and Claude Code continues with the dialog's no-action default. Set [`dialogExpiry`](/docs/en/settings-reference#dialogexpiry) to adjust or disable the deadline. Requires Claude Code v2.1.224 or later.
* **Unanswered Fable usage-credits prompts can end the turn**: the [consent prompt](/docs/en/model-config#fable-and-usage-credits) can close at the [`dialogExpiry`](/docs/en/settings-reference#dialogexpiry) deadline. Claude Code then [ends the turn](/docs/en/errors#the-prompt-to-confirm-went-unanswered) without sending the request.
* **Some commands are local-only**: commands such as `/resume` and `/claude-api` don't work when you type them from mobile or web. Claude can still [load the `/claude-api` skill automatically](/docs/en/skills#work-on-claude-api-projects) there. The following work from mobile and web:
  * Text-output commands: `/compact`, `/clear`, `/context`, `/usage`, `/exit`, `/usage-credits`, `/recap`, and `/reload-plugins`. The `/exit` and `/reload-plugins` commands work only when the session runs in an interactive terminal.
  * `/model`, `/effort`, `/fast`, `/color`, and `/rename`: pass the value as an argument, for example `/model sonnet` or `/effort high`. From mobile and web, `/model` and `/effort` take the argument in place of the terminal picker or slider.
  * `/fast on`: if the session runs in server mode or the Desktop app, use the **Fast mode** switch in the model menu at claude.ai/code instead. Check the [cost](/docs/en/fast-mode#understand-the-cost-tradeoff) first, since the switch applies right away. The switch requires the session to run Claude Code v2.1.340 or later.
  * `/mcp`: from the mobile app, returns a text summary of server status instead of opening the picker. On the web, `/mcp` on its own opens a directory of [claude.ai connectors](/docs/en/mcp#use-mcp-servers-from-claude-ai) instead of returning the summary. The `reconnect`, `enable`, and `disable` [subcommands](/docs/en/commands#all-commands) work from both when the session runs in an interactive terminal. `/mcp reconnect` with no server name retries every server that has failed or needs authentication. To authorize a claude.ai connector without the picker, see [Authorize a connector again from your shell](#authorize-a-connector-again-from-your-shell).
  * `/config`: from the mobile app, pass `key=value` to set a setting, or run it with no argument to list the keys you can set. On the web, `/config` opens **Settings > Code** instead.
  * If you're a Team or Enterprise member without billing access, `/usage-credits` from mobile or web doesn't send a [usage-credits request to your admin](/docs/en/costs#add-usage-credits-to-your-subscription). Sending requires a confirmation that appears only in the interactive CLI, so the command tells you to run it there instead.
  * `/autocompact`, from v2.1.221: pass the window size as an argument, for example `/autocompact 500k`.
  * `/advisor`, from v2.1.260: pass the model as an argument, for example `/advisor opus`, or pass `off` to turn the advisor off.
  * `/output-style`, from v2.1.269: pass the style name as an argument, for example `/output-style concise`, or run it with no argument to list the styles. From mobile and web, you can list and select only [built-in styles](/docs/en/output-styles#built-in-output-styles). To use a [custom style](/docs/en/output-styles#create-a-custom-output-style), select it in the session itself.
  * `/focus`, from v2.1.281: pass `on` or `off` as an argument, for example `/focus on`, or run it with no argument to toggle the [focus view](/docs/en/commands#all-commands). Both forms apply to the current session only and leave your saved selection unchanged.
  * `/plan` and `/subtask`, from v2.1.345 with [feature-flag fetching](/docs/en/env-vars#features-that-need-feature-flag-fetching) on: pass the task as an argument, for example `/plan fix the auth bug`.
  * [`/autofix-pr`](/docs/en/claude-code-on-the-web#auto-fix-pull-requests), from v2.1.345 with feature-flag fetching on: select **Start auto-fix** when the app asks, then give your instructions in the cloud session that starts.
  * [`/ultrareview`](/docs/en/ultrareview), from v2.1.345 with feature-flag fetching on: select **Run ultrareview** when Claude Code asks.

## Authorize a connector again from your shell

When a claude.ai connector needs authentication in a session you drive over Remote Control, the `/mcp` panel isn't available from the mobile app or the web. Get the authorization link from a terminal on the machine where the session runs, then open the link on the device you're using. You can't run the command from the mobile app or the web. A line you send from there that starts with `!` goes to Claude as a message and doesn't run in [shell mode](/docs/en/interactive-mode#shell-mode-with-prefix).

**1. Get the authorization link**

In a terminal on the machine where the session runs, such as over SSH, run `claude mcp login` with the connector's name in quotes. A connector's name starts with `claude.ai`, such as `claude.ai Slack` for the Slack connector. The following command gets the link for the Slack connector:

```bash theme={null}
claude mcp login "claude.ai Slack" --no-browser
```

The command prints a claude.ai link and exits. Open the link in your browser and finish authorizing on claude.ai. `--no-browser` keeps the command from opening a browser on that machine, which might not be the device you're using.

**2. Use the connector in a session**

Start a new session, or reconnect the connector in the session that's already running:

* **New session**: a session you start after authorizing connects to the connector without any further step.
* **Running session**: run `/mcp reconnect` with the same name and no quotes, at the Claude Code prompt or from the mobile app or the web. To check that your session accepts the command from there, see the `/mcp` entry under [which commands work from mobile and web](#limitations).

The following command reconnects the Slack connector:

```text theme={null}
/mcp reconnect claude.ai Slack
```

In the terminal, Claude Code says it reconnected to `claude.ai Slack`. From the mobile app or the web, the reply is `Reconnected "claude.ai Slack".`

## Troubleshooting

### "Remote Control disconnected" or "Can't reach"

At [claude.ai/code](https://claude.ai/code) or in the Desktop app, **Remote Control disconnected** or a **Can't reach** message means your browser or app lost contact with Claude Code on your computer. Neither message tells you whether Claude or a subagent you were watching is still working on your computer. On that computer, check the state Claude Code is in and follow the matching step to reconnect:

* **An interactive session shows `Remote Control disconnected`**: follow [the reconnect steps for the reason that line gives](#session-ended-elsewhere)
* **Claude Code is running and shows no failure**: an interactive session reconnects by itself once the machine is awake and online, so you don't need to act. If you used `claude remote-control`, see **Extended network outage** under [Limitations](#limitations)
* **Claude Code isn't running**: [start it again and bring the session back](#resume-sessions-after-stopping-the-server)

### "Remote Control requires a claude.ai subscription"

You're not signed in with a claude.ai account, or another credential is taking precedence over your login. The message takes one of these forms:

* Signed out, from `/remote-control`: `Remote Control requires a claude.ai subscription.` or `/remote-control requires a claude.ai subscription.`
* Signed out, from `claude remote-control`: `You must be logged in to use Remote Control. Remote Control is only available with claude.ai subscriptions.`
* Signed in, but an API key or token is in use: `Remote Control requires claude.ai subscription auth.` followed by the credential in use, such as `ANTHROPIC_API_KEY is set, so this session is using API-key auth`. An `apiKeyHelper` setting and `ANTHROPIC_AUTH_TOKEN` are named the same way.

In your shell, run `claude auth login`. If the message names another credential, remove it and restart Claude Code:

* **`ANTHROPIC_API_KEY` or `ANTHROPIC_AUTH_TOKEN`**: remove it wherever it's set, in your shell environment or the [`env` block](/docs/en/settings-reference#env) of a settings file
* **`apiKeyHelper`**: remove that setting

### "Remote Control requires a full-scope login token"

You're authenticated with a long-lived token from `claude setup-token` or the `CLAUDE_CODE_OAUTH_TOKEN` environment variable. These tokens can't establish Remote Control sessions. Remove `CLAUDE_CODE_OAUTH_TOKEN` from your shell environment or the `env` block of your [settings file](/docs/en/settings-reference#env), run `claude auth login`, then restart Claude Code.

### "Unable to determine your organization for Remote Control eligibility"

Your cached account information is stale or incomplete. Run `claude auth login` to refresh it.

### "Remote Control isn't enabled for this account"

Claude Code checked Remote Control availability for the account you're signed in with and the check came back off. The usual cause is cached entitlements that are out of date after a plan change. Run `claude auth logout` then `claude auth login` to refresh them, and update Claude Code if you're on an old version.

Run `claude doctor` to see which individual eligibility check failed.

Before v2.1.239, this message read "Remote Control is not yet enabled for your account".

### "Couldn't verify Remote Control eligibility"

Claude Code could not reach the feature-flag service to check whether Remote Control is enabled for your account, typically because you are offline or a proxy is blocking the request. Retry once you have network access, or run `claude doctor` for details. The related message "Couldn't verify your organization's Remote Control policy" means Claude Code hit an error reading that policy, and has the same fix.

### "Remote Control requires feature-flag evaluation"

An [environment variable](/docs/en/env-vars#features-that-need-feature-flag-fetching) that turns off feature-flag evaluation is set, and the full message names the variable Claude Code found. On versions before 2.1.154, the same configuration produces "Remote Control is not yet enabled for your account" instead. What to do depends on the variable the message names:

* **`CLAUDE_CODE_DISABLE_NONESSENTIAL_TRAFFIC`, `CLAUDE_CODE_DISABLE_FEATURE_FLAGS`, or `DISABLE_GROWTHBOOK`**: unset the variable wherever it's set, in your shell environment or in the `env` block of a [`settings.json` file](/docs/en/settings-reference#all-settings).
* **`DISABLE_TELEMETRY` or `DO_NOT_TRACK`**: on a Pro, Max, Ultra, Team, or Enterprise plan with `CLAUDE_CODE_DISABLE_FEATURE_FLAGS` and `DISABLE_GROWTHBOOK` unset, Remote Control stays available with these variables set, unless your organization requires [Trusted Devices](#trusted-devices). If it does, unset the variable wherever it's set to use Remote Control. On v2.1.154 through v2.1.282, you see this message with either variable set, so update Claude Code to a version that meets the [requirement for these variables](#requirements).

### "Remote Control is only available when using Claude via api.anthropic.com"

The session isn't talking to the Anthropic API directly, which Remote Control requires. This happens on Amazon Bedrock, Google Cloud's Agent Platform, and Microsoft Foundry. It also happens when [`ANTHROPIC_BASE_URL`](/docs/en/env-vars) points at a host other than `api.anthropic.com`, such as an [LLM gateway](/docs/en/llm-gateway) or proxy, even if you sign in with claude.ai. See the [error reference](/docs/en/errors#remote-control-requires-the-anthropic-api) for the full cause list.

The message names what routed the session away from the Anthropic API, such as `CLAUDE_CODE_USE_BEDROCK` or a custom `ANTHROPIC_BASE_URL`. If you have an eligible claude.ai login, unset the named variable, remove it from the `env` key in [settings](/docs/en/settings) if you set it there, and restart the session.

### "Remote Control is disabled by your organization's policy"

A policy blocks Remote Control. Check these causes in order:

* **The error mentions `disableRemoteControl`**: remove the key from your settings files. If it's in [managed settings](/docs/en/managed-settings), ask your administrator. Changing your sign-in or the organization toggle won't help.
* **Your claude.ai plan is Pro, Max, or Ultra**: Claude Code is still signed in under a Team or Enterprise organization from an earlier login, so it checks that organization's Remote Control policy. Run `/status` to see which plan and organization your sign-in uses. Run `claude auth logout` then `claude auth login` to sign in again under your current plan.
* **The message doesn't say to contact your organization admin**: with the [HIPAA configuration](/docs/en/hipaa-setup) applied, Remote Control is off by default, and an Owner can turn it on once the unified HIPAA configuration is applied. Before v2.1.267, this case showed "Remote Control isn't available for your organization due to its compliance policy" instead.
  * **To check**: run `/status` and look for `HIPAA` on the `Organization configuration` line
  * **To turn it on**: ask an Owner to follow [Cloud sessions and Remote Control under the HIPAA configuration](/docs/en/hipaa-setup#cloud-sessions-and-remote-control-under-the-hipaa-configuration), then restart Claude Code
* **Remote Control works for others in your organization but not for you**: if your Enterprise organization manages your access with [custom roles](https://support.claude.com/en/articles/13930452), your roles can be the cause. Remote Control needs both the cloud sessions permission and the **Claude Code remote control** permission. Ask an Owner to check whether your roles include both and add what's missing at [**Organization settings > Roles**](https://claude.ai/admin-settings/roles).
* **An Owner sees a [Zero Data Retention](/docs/en/zero-data-retention) banner in [admin settings](https://claude.ai/admin-settings/claude-code)**: Remote Control isn't available for your organization, and an Owner can't turn it on.
* **Otherwise, an Owner hasn't enabled it for your organization**: Remote Control is off by default on Team and Enterprise plans. An Owner can enable it at [claude.ai/admin-settings/claude-code](https://claude.ai/admin-settings/claude-code) by turning on the **Remote Control** toggle. This toggle is a server-side organization setting.

Before v2.1.281, this message also appeared when Claude Code hadn't loaded your organization's policy on this machine, for example after starting offline. Later versions report that state as [`Couldn't verify your organization's policy for remote control`](#couldnt-verify-your-organizations-policy-for-remote-control) instead.

### "Remote Control was turned off by your organization's policy"

Your organization's policy stopped allowing Remote Control while a session was connected, so Claude Code disconnected it. What happens to the session depends on how you started Remote Control:

* **With `/remote-control`, `claude --remote-control`, or [auto-connect](#enable-remote-control-for-all-sessions)**: the session keeps running without Remote Control, and Claude Code archives it at claude.ai
* **With `claude remote-control`**: the server stops and archives the sessions it was serving, then exits

To find one of these sessions again, open your [archived sessions](/docs/en/claude-code-on-the-web#find-an-archived-session) at claude.ai/code.

Remote Control doesn't reconnect on its own. To turn it back on after your organization allows it again, run `/remote-control` in the session or `claude remote-control` in your shell. Either command can fail with [`Remote Control is disabled by your organization's policy`](#remote-control-is-disabled-by-your-organizations-policy) until Claude Code on this machine has fetched the changed policy. An open session fetches it about once an hour.

### "Couldn't verify your organization's policy for remote control"

Claude Code couldn't fetch your organization's policy and has no saved copy on this machine to use instead, so it keeps Remote Control off until it can confirm that your organization allows it. This usually happens when you start Claude Code offline or before a VPN connects, or when a proxy interferes with the request. On a slow connection it can also appear while the first request is still in flight.

The message takes one of these forms:

* From `/remote-control` or `claude remote-control`: `Couldn't verify your organization's policy for remote control.` followed by what to do next
* From [auto-connect](#enable-remote-control-for-all-sessions) when a session starts: `couldn't verify your organization's policy — check your network connection and try again`, prefixed with `Remote Control failed` in the notification and `Remote Control disconnected` in the conversation. The session then leaves Remote Control off.

Restore your network connection first. Restart Claude Code if the message says to, then run `/remote-control` or run the command again. If the message keeps appearing, run `claude doctor` and read its `Organization policy` line, which says why the policy didn't load.

Before v2.1.281, this state showed `Remote Control is disabled by your organization's policy` instead.

### "Remote credentials fetch failed"

Claude Code couldn't obtain a short-lived credential from the Anthropic API to establish the connection. To see the full error, start a session from your shell with a debug log, then search the log for `code-session`:

```bash theme={null}
claude --remote-control --debug-file claude-debug.log
```

Common causes:

* Network or proxy issue: a firewall or proxy may be blocking the outbound HTTPS request. Remote Control requires access to the Anthropic API on port 443.
* Session creation failed: if you also see `Session creation failed — see debug log`, the failure happened earlier in setup. Run the same search to find the error.

### "working folder not found"

In the terminal running [`claude remote-control`](#start-a-remote-control-session), `Session failed: working folder not found:` followed by a quoted path means a session couldn't start because no folder exists at that path.

* **The server is still running**: restore the folder and start the session again, or stop the server
* **The server has exited**: run `claude remote-control` again from a folder that exists

Before v2.1.318, a session that failed this way showed `Session failed: spawn error:` and an `ENOENT` message that named a program file instead of the missing folder.

### "The program file this Remote Control started from is gone"

This warning in the terminal running [`claude remote-control`](#start-a-remote-control-session) means the program file the server started from is missing, and new sessions run the newer version that replaced it. To move the server to that version too, stop it and run `claude remote-control` again. If Claude Code is installed on network storage, restart the server now and follow [Install on network storage](/docs/en/setup#install-on-network-storage). Otherwise, new sessions start without a restart.

When the program file is gone and Claude Code finds no newer version to run, new sessions fail. The terminal shows an error such as `Session failed: program not found:`, or `Session failed: spawn error:` with `ENOENT`. Stop the server, [install Claude Code](/docs/en/setup#install-claude-code) again if `claude` doesn't run in your shell, and run `claude remote-control` again. Before v2.1.318, new sessions failed this way even with a newer version installed.

### "Couldn't reconnect to your Remote Control session"

When you resume a conversation with `claude --resume` or `claude --continue`, Claude Code reconnects to the Remote Control session recorded in that conversation. This message means the reconnection failed for a reason that may be temporary, such as a network interruption or a server error, so Claude Code can't confirm whether the remote session still exists.

The full message looks like this:

```text theme={null}
Couldn't reconnect to your Remote Control session. Retry, or start a fresh session without --resume.
```

Run `/remote-control` to retry the connection, or start a new session with `claude --remote-control` to create a new Remote Control session. Your local session keeps running without Remote Control in the meantime.

If the server reports that the previous session is gone, you don't see this message. Claude Code starts a new session in its place or shows [`Previous session is unavailable — run /remote-control to start a new one`](#previous-session-is-unavailable).

### "Previous session is unavailable — run /remote-control to start a new one"

Claude Code couldn't bring back the previous Remote Control session and stopped instead of starting a new one on its own. You can see this message after you resume a conversation with `claude --resume` or `claude --continue`, or after Claude Code [reconnects on its own following a disconnect](/docs/en/errors#remote-control-couldnt-refresh-your-login).

Run `/remote-control` to start a new Remote Control session under the current login; your local session keeps running without Remote Control in the meantime. The related message `Remote Control could not verify the signed-in account — run /remote-control to reconnect` has the same fix. If you run `/remote-control` after `Previous session is unavailable` without restarting Claude Code first, Claude Code leaves the conversation's earlier messages out of the new session.

### "Remote Control got an unexpected server response"

The Remote Control server accepted a request but replied in a form this version of Claude Code couldn't read, while creating the remote session or fetching its credentials. Exit Claude Code, run `claude update`, and resume the conversation with `claude --continue`. Then run `/remote-control` to reconnect.

### "Trusted devices now required — run /remote-control to start a new session"

This message means your Remote Control session started without the [Trusted Devices](#trusted-devices) requirement, and the requirement now applies to you. Your local session keeps running without Remote Control.

If you set `DISABLE_TELEMETRY` or `DO_NOT_TRACK`, check the [Remote Control requirement for these variables](#requirements) before you start a new session. At the Claude Code prompt in your terminal, run `/remote-control` to start a new Remote Control session. Then [open the new session](#connect-from-another-device) from your phone or browser. The new session has a different URL, and your phone or browser might not show the conversation's earlier messages.

### "Your organization requires Trusted Devices for Remote Control, but this device is not enrolled"

Your organization has [Trusted Devices](#trusted-devices) enabled and this machine has not enrolled yet. Run `/login` in Claude Code. Enrollment happens as part of sign-in.

### "session expired for trusted-device check"

Your sign-in is more than 18 hours old. Run `/login` in Claude Code, or confirm with Face ID, Touch ID, Windows Hello, or a passkey when claude.ai or the mobile app prompts you. See [Trusted Devices](#trusted-devices).

## Related resources

* [Use Claude Code in the cloud](/docs/en/claude-code-on-the-web): run sessions in the cloud instead of your machine, configured through [cloud environments](/docs/en/cloud-environments)
* [Cross-session messaging](/docs/en/cross-session-messaging): let Claude message your sessions on other machines or your [cloud sessions](/docs/en/claude-code-on-the-web)
* [Channels](/docs/en/channels): forward Telegram, Discord, or iMessage into a session so Claude reacts to messages while you're away
* [Authentication](/docs/en/authentication): set up `/login` and manage credentials for claude.ai
* [CLI reference](/docs/en/cli-reference): full list of flags and commands including `claude remote-control`
* [Security](/docs/en/security): how Remote Control sessions fit into the Claude Code security model
* [Data usage](/docs/en/data-usage): what data flows through the Anthropic API during local, Remote Control, and cloud sessions