# Automate work with scheduled tasks
Source: https://code.claude.com/docs/en/routines

Put Claude Code on autopilot. Create scheduled tasks, formerly routines, that run in the cloud on a schedule, on API calls, or on GitHub events.

> [!NOTE]
>
> Cloud scheduled tasks in Claude Code, which this page covers, are in research preview, including on Enterprise plans. Their behavior, limits, and API surface may change. On Enterprise plans with [Chat and Cowork unified](https://support.claude.com/en/articles/17444462-set-up-and-manage-the-new-unified-claude-experience-for-your-enterprise-organization) turned on, cloud scheduled tasks in claude.ai chat and Claude Cowork are generally available.
>
> On Team and Enterprise plans, one scheduled tasks toggle at [**Organization settings > Capabilities > Remote sessions**](https://claude.ai/admin-settings/capabilities) must be on for either kind of task. An Owner can't use it to allow the generally available kind and block the preview kind.

A cloud scheduled task, formerly a routine, is a saved Claude Code configuration: a prompt, one or more repositories, and a set of [connectors](/docs/en/mcp#use-mcp-servers-from-claude-ai), packaged once and run automatically. Scheduled tasks execute on Anthropic-managed cloud infrastructure, or on your organization's [self-hosted environment](/docs/en/self-hosted-environments) when routed there, so they keep working when your laptop is closed.

Each scheduled task can have one or more triggers attached to it:

* **Schedule**: run on a recurring cadence like hourly, nightly, or weekly, or once at a specific future time
* **API**: trigger on demand by sending an HTTP POST to the task's own endpoint with a bearer token
* **GitHub**: run automatically in response to repository events such as pull requests or releases

A single scheduled task can combine triggers. For example, a PR review task can run nightly, trigger from a deploy script, and also react to new PRs.

A scheduled task doesn't need a schedule:

* A task with only an API trigger runs when you call its endpoint.
* A task with only a GitHub trigger runs when a matching repository event occurs.

Scheduled tasks are available on Pro, Max, Ultra, Team, and Enterprise plans. Create and manage them at [claude.ai/code/routines](https://claude.ai/code/routines), or from the CLI with `/schedule`. The earlier name, routines, [still appears](#where-the-name-routines-still-appears).

> [!NOTE]
>
> Two other features schedule work on your machine instead of in the cloud: [Desktop scheduled tasks](/docs/en/desktop-scheduled-tasks) and [`/loop`](/docs/en/scheduled-tasks). To choose among all three, see [Compare scheduling options](/docs/en/scheduled-tasks#compare-scheduling-options).

Team and Enterprise Owners can turn off scheduled tasks for all members with the **Scheduled tasks** toggle at [**Organization settings > Capabilities > Remote sessions**](https://claude.ai/admin-settings/capabilities). When the toggle is off, existing scheduled tasks stop running and members can't create new ones.

If your Enterprise organization manages your access with [custom roles](https://support.claude.com/en/articles/13930452), you also need a role that includes the scheduled tasks permission. An Owner can add it in a role's **Remote sessions** section at [**Organization settings > Roles**](https://claude.ai/admin-settings/roles).

## Example use cases

Each example pairs a trigger type with the kind of work scheduled tasks are suited to: unattended, repeatable, and tied to a clear outcome.

* **Backlog maintenance**: a schedule trigger runs every weeknight in your repository, with your issue tracker added as a connector. The scheduled task reads issues opened since the last run, applies labels, and assigns owners based on the area of code referenced. It then posts a summary to Slack so the team starts the day with a groomed queue.
* **Alert triage**: your monitoring tool calls the scheduled task's API endpoint when an error threshold is crossed, passing the alert body as `text`. The task's prompt tells Claude to investigate the alert in the fire payload, so it pulls the stack trace and correlates it with recent commits in the repository. It then opens a draft pull request with a proposed fix and a link back to the alert. On-call reviews the PR instead of starting from a blank terminal.
* **Bespoke code review**: a GitHub trigger runs on `pull_request.opened`. The scheduled task applies your own review checklist and leaves inline comments for security, performance, and style issues. It also adds a summary comment so human reviewers can focus on design instead of mechanical checks.
* **Deploy verification**: your CD pipeline calls the scheduled task's API endpoint after each production deploy. The task runs smoke checks against the new build, scans error logs for regressions, and posts a go or no-go to the release channel before the deploy window closes.
* **Docs drift**: a schedule trigger runs weekly. The scheduled task scans merged PRs since the last run, flags documentation that references changed APIs, and opens update PRs against the docs repository for an editor to review.
* **Library port**: a GitHub trigger runs on `pull_request.closed` filtered to merged PRs in one SDK repository. The scheduled task ports the change to a parallel SDK in another language and opens a matching PR, keeping the two libraries in step without a human re-implementing each change.

## Create a scheduled task

Create a scheduled task [from the web or the Desktop app](#create-from-the-web), or [from the CLI](#create-from-the-cli). A task you create in one place shows up in all three.

Scheduled tasks run autonomously as full Claude Code cloud sessions. The session runs shell commands, uses [skills](/docs/en/skills), and calls any connectors you include. Those skills include the ones committed to the cloned repository. For a task in a project, check [which threads load them](/docs/en/claude-projects#what-threads-pick-up-from-your-repositories). You don't choose a permission mode when you create the task: see [Permission prompts during a run](#permission-prompts-during-a-run) for when a run stops to wait for you.

What a scheduled task can reach is determined by:

* The repositories you select
* The [environment's](/docs/en/cloud-environments) network access and variables
* The connectors you include

Scope each of those to what the task needs.

Scheduled tasks belong to your individual claude.ai account, and their runs count against its [usage and limits](#usage-and-limits). Anything a scheduled task does through your connected GitHub identity or connectors appears as you. Commits and pull requests carry your GitHub user, and Slack messages, Linear tickets, or other connector actions use your linked accounts for those services.

### Create from the web

**1. Open the creation dialog**

In a browser, go to [claude.ai/code/routines](https://claude.ai/code/routines). In the Desktop app's **Code** tab, click **Scheduled** in the sidebar, its **More** menu, or the tabs in **Your library**.

Click **New task** or **New** to open the **New scheduled task** dialog. Check for these screens before you continue:

* If a menu with **Local** and **Cloud** opens in the Desktop app, select **Cloud**.
* If a menu with **Set up manually** opens, select **Set up manually** to open the dialog.
* If a full page opens in place of the dialog, go to [Full-page form](#full-page-form).

**2. Name the task and write the prompt**

Give the scheduled task a descriptive name and write the prompt Claude runs each time. The prompt is the most important part: the task runs autonomously, so the prompt must be self-contained and explicit about what to do and what success looks like.

When a trigger fires, the session receives the saved prompt as its assignment and carries it out, rather than treating it as untrusted content that arrived mid-conversation. The trigger attests only that the prompt was stored ahead of time by an authorized session on your account. The fired prompt is therefore not live user input and can't act as approval or consent for actions during the run. Content the session fetches during the run keeps its normal handling.

**3. Select a trigger**

In the **Trigger** row, choose how the task starts. To combine several triggers, click **+** at the end of the row.

> [tab] Schedule
>
> Pick a preset frequency for a recurring run. See [Add a schedule trigger](#add-a-schedule-trigger) for timezone handling, late starts, custom cron intervals, and one-off runs.

> [tab] GitHub event
>
> Select the repository, the event to react to, and optional filters. See [Add a GitHub trigger](#add-a-github-trigger) for the full list of supported events and filter fields.

> [tab] API
>
> Select **API** here. When you click **Create**, the **API token** dialog shows the token once, so copy it before you close the dialog. See [Add an API trigger](#add-an-api-trigger) to copy the URL or generate a new token.

**4. Select repositories**

In the **Repository** row below **Trigger**, select one or more GitHub repositories for Claude to work in. If the row isn't there, expand **Advanced settings** and find **Repository** on the **General** tab.

> [!NOTE]
>
> If the row says **Picking a repository makes this a Claude Code task**, select a repository so the task runs Claude Code in a [cloud session](/docs/en/claude-code-on-the-web). If you skip the repository in that case and add only a schedule trigger, you create a scheduled task for claude.ai chat.

Each repository is cloned at the start of a run. Claude creates `claude/`-prefixed branches for its changes.

**5. Select an environment**

Find **Cloud environment** below **Trigger**, or under **Advanced settings > General** if it isn't there, and pick a [cloud environment](/docs/en/cloud-environments) for the task. If an environment is already selected, you can keep it or select a different one. Environments control what the cloud session has access to:

* **Network access**: set the level of internet access available during each run
* **Environment variables**: provide values Claude can use during each run. They're [visible to anyone who uses the environment](/docs/en/cloud-environments#what-carries-over-from-your-setup), so in an Anthropic-hosted environment, store keys for the APIs Claude calls during a run as [network secrets](/docs/en/cloud-environments#add-network-secrets) instead. That section also lists the requests that never get a secret
* **Setup script**: install dependencies and tools the task needs. The result is [cached](/docs/en/cloud-environments#environment-caching), so the script doesn't re-run on every session

The [**Default** environment](/docs/en/cloud-environments#the-default-environment) has **Limited** network access and **Allow package managers** checked. Its runs reach the [default allowlist](/docs/en/cloud-environments#default-allowed-domains): package registries, cloud provider APIs, container registries, and common development domains. See [Network access](/docs/en/cloud-environments#network-access) for when connectors need their hosts allowed.

If your task needs to reach your own services directly, or a domain outside that list, edit the environment's [network access](/docs/en/cloud-environments#network-access) before running. To use a separate environment, [create one](/docs/en/cloud-environments#configure-your-environment) first.

**6. Select a model and effort level**

Select a model in the prompt input's model selector for Claude to use on every run. For a Claude Code task, if the model offers [effort levels](/docs/en/model-config#adjust-effort-level), **Effort** in the same selector shows the current level. To change it, select another level. The selector's **Default** option offers no levels.

**7. Review connectors**

Expand **Advanced settings** and open the **Connectors** tab. All of your connected [MCP connectors](/docs/en/mcp) are included by default. Remove any the task doesn't need: Claude can use an included connector during a run, including writes. For when a run stops to ask you first, see [Permission prompts during a run](#permission-prompts-during-a-run).

**8. Create the task**

Click **Create**. The dialog closes and the new task's detail page opens. The task runs the next time one of its triggers matches. To start a run immediately, click **Run now** on the detail page.

To see what a run did, click it in the **History** list on the detail page. The run [opens as a full session](#view-and-interact-with-runs), a new one for each run, where you can see what Claude did, review changes, and create a pull request.

#### Full-page form

If a page titled **New scheduled task** opens in place of the dialog, fill in its fields:

* **Name**: enter one.
* **Instructions**: enter the prompt. In the same box, select the model, the effort level if the model offers one, the repositories, and the environment. For what each one controls, see the steps under [Create from the web](#create-from-the-web).
* **Select a trigger**: select **Schedule**, **GitHub event**, or **API**. For a schedule, see [Add a schedule trigger](#add-a-schedule-trigger). For a [GitHub event](#add-a-github-trigger), select a repository. For an [API trigger](#add-an-api-trigger), copy the token from the **API token** dialog that opens after you click **Create**, because it is shown once. To combine several triggers, click **Add another trigger**.
* **Connectors**: all of your connected connectors are included by default, so remove the ones the task doesn't need.

If **Create** is unavailable, hover over it to see what the form still needs. Click **Create**, and the task's detail page opens.

### Create from the CLI

Run `/schedule` in a CLI session to create a scheduled task conversationally. You can also pass a description directly, for a recurring task like `/schedule daily PR review at 9am` or a one-off like `/schedule clean up feature flag in one week`. Claude walks through the same information the web dialog collects, then saves the task to your account. The command is also available under the alias `/routines`.

If Claude replies that you need to authenticate or that it can't connect to your remote claude.ai account, no scheduled task was created. See [Troubleshooting](#troubleshooting).

To start a saved task from an API call or a GitHub event, add one of these triggers:

* **API trigger**: edit the task on the web at [claude.ai/code/routines](https://claude.ai/code/routines)
* **[GitHub trigger](#add-a-github-trigger)**: edit the task on the web, or ask Claude in the CLI

In an interactive session in [Manual mode](/docs/en/permission-modes), you see a permission prompt before Claude saves, changes, or runs a scheduled task. The prompt still appears if your [allow rules](/docs/en/permissions#manage-permissions) include `RemoteTrigger`, the tool behind `/schedule`. To stop these prompts, [switch](/docs/en/permission-modes#switch-permission-modes) to [auto mode](/docs/en/permission-modes#eliminate-prompts-with-auto-mode), where a classifier model, instead of you, allows or blocks most actions.

## Configure triggers

A scheduled task starts when one of its triggers matches. Add or remove a task's triggers at any time in the **Trigger** row of the task's [edit dialog](#edit-and-control-scheduled-tasks).

When a task has two or more triggers, each one has a trash icon in that dialog. To remove a schedule or GitHub event trigger, click its trash icon, then **Save changes**. To remove an API trigger, [delete its token](#add-an-api-trigger) instead.

### Add a schedule trigger

A schedule trigger runs the task on a recurring cadence, or once at a specific future time. In the task's creation or edit dialog on the web, pick a preset frequency such as hourly, daily, or weekly:

* **Runs on the hour**: if you schedule a run exactly on the hour, such as 9:00, it can start several minutes late. To start close to the scheduled time, pick a few minutes past the hour, for example 9:07.
* **Custom intervals**: for a cadence the presets lack, create the task and select **Custom** in its [edit dialog](#edit-and-control-scheduled-tasks). Then enter a cron expression, such as `0 */2 * * *` for every two hours. To set one from the CLI, run [`/schedule update`](#manage-scheduled-tasks-from-the-cli). Expressions that run more often than once per hour are rejected.
* **Time zone**: when you pick a preset frequency, enter the time in your local time zone.
* **Cron expression time zone**: when the expression is five fields alone, write the hours in UTC, so `0 9 * * 1-5` runs at 9:00 AM UTC on weekdays. If the field opens with a `CRON_TZ=` prefix, keep it and write the hours in its zone, or delete it and write them in UTC.

#### Schedule a one-off run

A one-off schedule runs the task a single time at a specific timestamp. For example, use it to:

* Remind yourself later in the week
* Open a cleanup PR after a rollout finishes
* Start follow-up work after an upstream change ships

After the task runs, it turns itself off and the web UI marks it as **Completed**. To run it again, open the task's [edit dialog](#edit-and-control-scheduled-tasks) on the web and select **One-time** or **Once**, whichever label your dialog shows. Then set a new date and time in your local time zone and save.

Create a one-off run from the CLI by describing the time in natural language. Claude resolves the phrase against the current time and confirms the absolute timestamp before saving.

```text theme={null}
/schedule tomorrow at 9am, summarize yesterday's merged PRs
```

```text theme={null}
/schedule in 2 weeks, open a cleanup PR that removes the feature flag
```

One-off runs count against the same hourly limit as other scheduled runs. See [Usage and limits](#usage-and-limits) for details.

### Add an API trigger

An API trigger gives a scheduled task a dedicated HTTP endpoint. POSTing to the endpoint with the task's bearer token starts a new session and returns a session URL. Use this to wire Claude Code into alerting systems, deploy pipelines, internal tools, or anywhere you can make an authenticated HTTP request.

Add an API trigger on the web, either while you [create the task](#create-from-the-web) or later with the steps below. You can't add an API trigger or manage its token from the CLI.

**1. Open the task for editing**

Go to [claude.ai/code/routines](https://claude.ai/code/routines), click the scheduled task you want to trigger via API, then open the menu next to its name and select **Edit**. The **Edit scheduled task** dialog opens.

**2. Add an API trigger**

In the **Trigger** row, click **+** and select **API** from the menu that opens. A panel with the **Fire URL** and **Token** for this task appears.

**3. Copy the URL and generate a token**

Copy the **Fire URL**. Click **Generate token**, then copy the token from the **Token generated** dialog immediately. The token is shown once and can't be retrieved later, so store it somewhere secure such as your alerting tool's secret store.

The API trigger takes effect as soon as you generate the token. You don't need to click **Save changes**, so close the dialog when you're done.

**4. Call the endpoint**

Send the token in the `Authorization: Bearer` header when you POST to the URL. [Trigger a scheduled task](#trigger-a-scheduled-task) shows a complete example.

Each scheduled task has its own token, scoped to triggering that task only. To turn off API access or rotate the token, [open the task's **Edit scheduled task** dialog](#edit-and-control-scheduled-tasks) again. Both controls are next to the token in the API trigger's panel and take effect immediately:

* **Turn off API access**: click **Delete token**, the trash icon next to **Regenerate**. This removes the API trigger
* **Rotate the token**: click **Regenerate**. The previous token stops working, and the **Token generated** dialog shows the new one once

#### Trigger a scheduled task

Send a POST request to the `/fire` endpoint with the bearer token in the `Authorization` header. The request body accepts an optional `text` field for run-specific context such as an alert body or a failing log, passed to the task alongside its saved prompt. The value is freeform text and is not parsed: if you send JSON or another structured payload, the task receives it as a literal string.

The `text` value doesn't reach the routine as a bare message. It arrives wrapped in a `<routine-fire-payload>` block that labels it as untrusted data and tells Claude not to follow instructions inside it unless the routine's own prompt says to. The same wrapping applies to text supplied with **Run now** in the web UI.

This means a routine's saved prompt must opt in to acting on fire text: write the prompt to reference the payload explicitly, for example "Investigate the alert described in the routine-fire-payload block", or the routine treats the text as inert context. Anyone holding the bearer token can send `text`, so the wrapper makes fire text from a leaked token arrive labeled as untrusted data rather than as direct instructions to your routine.

The example below triggers a scheduled task from a shell. The task ID and token shown are placeholders: replace them with the URL and token you copied when [adding the API trigger](#add-an-api-trigger), or the request fails with a `401` authentication error:

```bash theme={null}
curl -X POST https://api.anthropic.com/v1/claude_code/routines/trig_01ABCDEFGHJKLMNOPQRSTUVW/fire \
  -H "Authorization: Bearer sk-ant-oat01-xxxxx" \
  -H "anthropic-beta: experimental-cc-routine-2026-04-01" \
  -H "anthropic-version: 2023-06-01" \
  -H "Content-Type: application/json" \
  -d '{"text": "Sentry alert SEN-4521 fired in prod. Stack trace attached."}'
```

A successful request returns a JSON body with the new session ID and URL:

```json theme={null}
{
  "type": "routine_fire",
  "claude_code_session_id": "session_01HJKLMNOPQRSTUVWXYZ",
  "claude_code_session_url": "https://claude.ai/code/session_01HJKLMNOPQRSTUVWXYZ"
}
```

Open the session URL in a browser to watch the run in real time, review changes, or continue the conversation manually.

> [!WARNING]
>
> The `/fire` endpoint ships under the `experimental-cc-routine-2026-04-01` beta header. Request and response shapes, rate limits, and token semantics may change while the feature is in research preview. Breaking changes ship behind new dated beta header versions, and the two most recent previous header versions continue to work so that callers have time to migrate.

#### API reference

For the full API reference, including all error responses, validation rules, and field limits, see [Trigger a routine through the API](https://platform.claude.com/docs/en/api/claude-code/routines-fire) in the Claude Platform documentation.

The `/fire` endpoint is available to claude.ai users only and is not part of the Claude Platform API surface.

### Add a GitHub trigger

A GitHub trigger starts a new session automatically when a matching event occurs on a connected repository. Claude Code doesn't reuse sessions across events, so two PR updates produce two independent sessions. If a pull request doesn't start a session, see [Supported events](#supported-events).

If each run of your task opens a new [project](/docs/en/claude-projects) thread, GitHub events can't start the task. Use a [schedule](#add-a-schedule-trigger) or [API trigger](#add-an-api-trigger) instead.

> [!NOTE]
>
> GitHub webhook events are subject to per-task and per-account hourly caps. Events beyond the limit are dropped until the window resets.

The Claude GitHub App must be installed on the repository you want to subscribe to, whichever surface you configure the trigger from.

* Configure GitHub triggers from the web UI, which prompts you to install the app when it's missing. Follow the steps below to configure one on the web.
* From the CLI, install the app from the [GitHub App page](https://github.com/apps/claude) first, then ask Claude to attach a GitHub trigger to an existing scheduled task, for example `/schedule add a GitHub trigger to my nightly review for pull requests opened in acme/webapp`. The CLI path requires Claude Code v2.1.225 or later. When Claude adds the trigger, it replies with a link to the task the trigger fires.

**1. Open the task for editing**

Go to [claude.ai/code/routines](https://claude.ai/code/routines), click the scheduled task, then open the menu next to its name and select **Edit**. The **Edit scheduled task** dialog opens.

**2. Add a GitHub event trigger**

In the **Trigger** row, click **+** and select **GitHub event** from the menu that opens.

> [!NOTE]
>
> Running `/web-setup` in the CLI grants repository access for cloning, but it does not install the Claude GitHub App and does not enable webhook delivery.

**3. Configure the trigger**

Change the repository if needed, choose an event from the [supported events](#supported-events) list, and optionally add filters. Then click **Save changes** at the bottom of the dialog to apply the trigger.

#### Supported events

You can trigger a cloud scheduled task on GitHub events in the following categories. Within each category you can pick a specific action, such as `pull_request.opened`, or react to all actions in the category.

| Event | Triggers when |
| :- | :- |
| Pull request | A PR is opened, closed, assigned, labeled, synchronized, or otherwise updated |
| Release | A release is created, published, edited, or deleted |
| Issue | An issue is opened, edited, closed, reopened, labeled, assigned, or otherwise updated |

If a pull request event doesn't start a session, check the following:

* **Whether the pull request comes from a fork**: pull requests from forks don't start sessions
* **Whether the pull request is a draft**: by default, opening or updating a draft doesn't start a session. To start a session when a draft is marked ready, choose **Ready for review** or **All pull request events** as the trigger's event.
* **Who has write access**: if the repository is public, check that the pull request's author and whoever caused the event, for example by adding a label, both have write access to it

The task's **History** list doesn't show the events skipped for these reasons.

#### Filter pull requests

Use filters to narrow which pull requests start a new session. All filter conditions must match for the scheduled task to trigger. The available filter fields are:

| Filter | Matches |
| :- | :- |
| Author | PR author's GitHub username |
| Title | PR title text |
| Body | PR description text |
| Base branch | Branch the PR targets |
| Head branch | Branch the PR comes from |
| Labels | Labels applied to the PR |
| Is draft | Whether the PR is in draft state |
| Is merged | Whether the PR has been merged |

Each filter pairs a field with an operator: equals, contains, starts with, is one of, is not one of, or matches regex.

The `matches regex` operator tests the entire field value, not a substring within it. To match any title containing `hotfix`, write `.*hotfix.*`. Without the surrounding `.*`, the filter matches only a title that is exactly `hotfix` with nothing before or after. For literal substring matching without regex syntax, use the `contains` operator instead.

A few example filter combinations:

* **Auth module review**: base branch `main`, head branch contains `auth-provider`. Sends any PR that touches authentication to a focused reviewer.
* **Drafts only**: is draft is `true`. Runs the task while a PR is still a draft.
* **Label-gated backport**: labels include `needs-backport`. Triggers a port-to-another-branch task only when a maintainer tags the PR.

## Manage scheduled tasks

Click a scheduled task in the list to open its detail page. The detail page shows the task's repositories, connectors, prompt, schedule, API tokens, GitHub triggers, and a list of past runs.

### View and interact with runs

Click any run to open it as a full session. From there you can see what Claude did, review changes, create a pull request, or continue the conversation. To rename, archive, or delete the run's session, use the **⋯** menu next to the session title.

Under **History** on the task's detail page, each finished run's row ends with **Error** if the run failed, **Cancelled** if it was cancelled, and neither word if it succeeded. The **Status** filter names the same three outcomes **Failed**, **Cancelled**, and **Succeeded**. These outcomes say how the session ended, not whether Claude completed the work your prompt describes, so open the run and read its transcript to see what happened.

* **Succeeded**: the session ended without Claude Code reporting a failure. Blocked network requests, missing connector tools, and work Claude couldn't complete appear in the transcript rather than on the row
* **Failed**: the session didn't finish normally. For example, it stopped unexpectedly, ended on an error, or was archived before the run started
* **Cancelled**: the run didn't fail, and its session was archived. If you archive the session of a run that succeeded, the run changes to **Cancelled**. Nothing in the task needs to change

If a warning appears under **History**, see [Warnings under History](#the-last-run-didnt-start).

### Edit and control scheduled tasks

From the detail page you can:

* Click **Run now** to start a run immediately without waiting for the next scheduled time.
* Use the on/off switch at the top of the page to pause or resume the schedule. Paused tasks keep their configuration but don't run until you turn them back on.
* Open the menu next to the task's name and select **Edit** to change the name, prompt, repositories, environment, connectors, or any of the task's triggers. The **Edit scheduled task** dialog opens with the same layout as the [creation dialog](#create-from-the-web). To add a trigger, click **+** in the **Trigger** row. Click **Save changes** to apply your edits. API token actions take effect immediately, without **Save changes**.
* Open the same menu and select **Delete** to delete the task.

If a scheduled task turns itself off, such as after a [one-off run](#schedule-a-one-off-run), and stays off for 30 days, the task may be deleted automatically.

### Manage scheduled tasks from the CLI

Run `/schedule list` to see your scheduled tasks, `/schedule update` to change one, or `/schedule run` to start one immediately.

You can also ask about a scheduled task's run history, for example `/schedule why did my nightly review do nothing this morning?`. Claude lists the task's recent runs with their status and a link to [open each run on the web](#view-and-interact-with-runs). It also reads a run's log to explain what happened, including tool errors, permission denials, and the final result. Requires Claude Code v2.1.227 or later.

### Repositories and branch permissions

Scheduled tasks need GitHub access to clone repositories. When you create a scheduled task from the CLI with `/schedule`, Claude checks whether your account has GitHub access for the repository you ran it from. If it doesn't, Claude adds a setup note naming how to grant it.

> [!NOTE]
>
> See [GitHub authentication options](/docs/en/claude-code-on-the-web#github-authentication-options) for the two ways to grant access. On Team and Enterprise plans, an [Owner](/docs/en/server-managed-settings#access-control) of your Claude organization has to turn on each method before you can use it; see [Connect GitHub](/docs/en/web-quickstart#connect-github).

If your GitHub connection is missing or expired when a run is due, the scheduled task skips runs until you reconnect, for up to 72 hours. Reconnect GitHub within that window and the task resumes on its own. After 72 hours without a connection, the task turns off, and you turn it back on after reconnecting GitHub.

Each repository you add is cloned on every run. Claude starts from the repository's default branch unless your prompt specifies otherwise. If a [GitHub pull request event](#add-a-github-trigger) triggers the run and the pull request's repository is the task's first repository, that repository starts from the pull request's head commit instead.

Claude pushes its work to a branch prefixed with `claude/` unless your prompt directs it to push to another branch. To control which branches a run can push to, use branch protection rules or rulesets on GitHub. For runs on Anthropic-managed infrastructure, and for self-hosted runs that push through [Anthropic's git proxy](/docs/en/self-hosted-environments-deploy#use-the-anthropic-git-proxy), GitHub applies them to the GitHub access you connected, so a rule that access can bypass doesn't block a run's push. A self-hosted run that pushes with the git credentials your deployment provides is checked against those instead. See [Configure git](/docs/en/self-hosted-environments-deploy#configure-git).

### Connectors

Scheduled tasks can use your connected MCP connectors to read from and write to external services during each run. For example, a task that triages support requests might read from a Slack channel and create issues in Linear.

Connectors are the [claude.ai integrations](/docs/en/mcp#use-mcp-servers-from-claude-ai) on your account. MCP servers you added locally in the CLI with `claude mcp add` are stored on your machine rather than your claude.ai account, so they do not appear in the connectors list. To use one of those servers in a scheduled task, add it as a connector or declare it in the repository:

* **As a connector**: add it as a connector at [claude.ai/customize/connectors](https://claude.ai/customize/connectors)
* **In the repository**: for a scheduled task with one repository, you can instead declare the server in a committed [`.mcp.json`](/docs/en/mcp#project-scope), unless the task runs as threads in a [project](/docs/en/claude-projects#what-threads-pick-up-from-your-repositories). If it does, add the server as a connector.

When you create a scheduled task, all of your currently connected connectors are included by default. Remove any that aren't needed to limit which tools Claude has access to during the run. You can also add connectors directly from the task's creation or edit dialog.

To manage or add connectors outside of that dialog, visit [claude.ai/customize/connectors](https://claude.ai/customize/connectors) or use `/schedule update` in the CLI.

### Permission prompts during a run

> [!NOTE]
>
> For a task that runs in your organization's self-hosted environment, see [Permissions and tool approval](/docs/en/self-hosted-environments-configuration#permissions-and-tool-approval).

When a run starts a new session on Anthropic's cloud, that session begins in [auto mode](/docs/en/permission-modes#eliminate-prompts-with-auto-mode) unless auto mode is unavailable. In auto mode, a classifier model allows or blocks actions that would otherwise wait for your approval.

A run can still stop and wait for you to answer a permission prompt, for example:

* **Actions that prompt even in auto mode**: for example, an action that matches an [ask rule](/docs/en/permissions#manage-permissions). See [How auto mode evaluates actions](/docs/en/permission-modes#how-auto-mode-evaluates-actions)
* **Repeated blocks**: once blocks reach auto mode's [repeated-block thresholds](/docs/en/permission-modes#repeated-block-thresholds), a permission prompt can appear in the run's session

If auto mode is unavailable, such as when your organization turned it off or the task's model doesn't support it, the run keeps the permission mode it launched in. To answer a waiting prompt, open the run from the task's [detail page](#view-and-interact-with-runs).

> [!NOTE]
>
> If your organization [set a connector tool to `ask`](/docs/en/mcp#organization-controls-on-connector-tools), a scheduled task can run without that tool instead of waiting for your approval. If the task needs the tool, ask an [Owner](/docs/en/server-managed-settings#access-control) to remove the `ask` restriction.

In a [project](/docs/en/claude-projects), a run can continue a thread rather than start a new session. That run keeps whatever permission mode the thread is in at the time. To answer a permission prompt waiting in that thread, see [Unblock a thread waiting on approval](/docs/en/claude-projects#unblock-a-thread-waiting-on-approval).

### When a run publishes an artifact without asking

During a run in [auto mode](#permission-prompts-during-a-run), Claude publishes an [artifact](/docs/en/artifacts) without asking you once the classifier allows the publish. You're still asked first when, for example, the publish matches an [ask rule](/docs/en/permissions#manage-permissions). A new artifact starts private. To let others open it, [share it](/docs/en/artifacts#share-an-artifact). The [Accept edits rules](#artifacts-in-accept-edits-mode) that follow don't apply in auto mode.

To keep a page current with a scheduled task, give the task an artifact you already published. If a run doesn't update the artifact, open the run from the task's [detail page](#view-and-interact-with-runs) to answer a permission prompt or see what Claude couldn't change.

#### Artifacts in Accept edits mode

When a scheduled task's schedule or **Run now** starts a run, Claude can publish a new [artifact](/docs/en/artifacts) without asking. The new artifact starts private. If the publish declares runtime capabilities for the page, such as [connector calls](/docs/en/artifacts#pull-live-data-with-mcp-connectors) or [file downloads](/docs/en/artifacts#offer-a-file-download), Claude either asks first or can't add those capabilities.

In those runs, Claude can republish an existing artifact without asking when all of these are true:

* You can edit the artifact and it belongs to your own organization
* If the publish carries more than the page, such as supporting files, you own the artifact
* The artifact isn't shared publicly
* If the artifact is shared with specific people or your organization, its viewers don't automatically see each new version
* The publish doesn't force over a newer version
* The publish doesn't declare runtime capabilities for the page
* The existing page holds no grant that reaches beyond the page, such as [connector calls](/docs/en/artifacts#pull-live-data-with-mcp-connectors)

In other cases, including a run that an API or GitHub trigger starts, Claude either asks first or can't make the change.

### Environments and network access

Each scheduled task uses a [cloud environment](/docs/en/cloud-environments) that controls network access, environment variables, and setup scripts. The task inherits the environment's network policy on every run.

> [!NOTE]
>
> If your organization has the unified HIPAA configuration applied, the default allowlist and the steps in this section don't apply. Follow [Network access with the unified HIPAA configuration](/docs/en/cloud-environments#network-access-with-the-unified-hipaa-configuration). A run that starts a new session uses the change you make there.

The **Default** environment uses **Limited** access with **Allow package managers** checked, so its runs reach the [default allowlist](/docs/en/cloud-environments#default-allowed-domains). A request to a blocked host fails with [an error such as a `403` or `ENOTFOUND`](/docs/en/errors#host-not-allowed-in-a-cloud-session).

To allow additional domains on one of your own environments, follow these steps. An [organization-shared environment](/docs/en/cloud-environments#organization-shared-environments) opens read-only here, so an Owner changes its network access from the **Cloud environments** page in [admin settings](https://claude.ai/admin-settings) instead.

**1. Open the task for editing**

Go to [claude.ai/code/routines](https://claude.ai/code/routines), click the scheduled task, then open the menu next to its name and select **Edit**. The **Edit scheduled task** dialog opens.

**2. Open the environment selector**

Find **Cloud environment** below **Trigger**, or under **Advanced settings > General** if it isn't there. Click the cloud icon showing your environment's name, such as **Default**.

**3. Open the environment settings**

Hover over the environment in the list and click the settings icon that appears on the right.

**4. Add the domains**

In the **Edit cloud environment** dialog, select **Limited** under **Network access** and enter your domains in **Allowed domains**. Check **Allow package managers** to allow the [default allowlist](/docs/en/cloud-environments#default-allowed-domains) alongside your own domains. Select **Full** instead for unrestricted access.

**5. Save**

Click **Save changes** in the **Edit cloud environment** dialog, then close the **Edit scheduled task** dialog behind it. The new policy applies from the next run.

See [Network access](/docs/en/cloud-environments#network-access) for details on access levels and the default allowlist.

## Usage and limits

Scheduled tasks draw down subscription usage the same way interactive sessions do. See your current consumption at [claude.ai/settings/usage](https://claude.ai/settings/usage).

Separately from subscription usage, each way of starting a run has an hourly limit:

| Action | Limit | Counted for | Over the limit |
| :- | :- | :- | :- |
| Scheduled runs, including one-off runs | 100 per hour | Your account | The run waits until the limit resets |
| **Run now**, API fires, and setting a one-off task to run again | 30 per hour | Each scheduled task, one count shared by all three | The action fails until the limit resets |
| **Run now** and setting a one-off task to run again | 100 per hour | Your account | Same |
| API fires | 100 per hour | Your account, counted separately from **Run now** | Same |
| GitHub events | See [Add a GitHub trigger](#add-a-github-trigger) | | |

None of these hourly limits has overage.

When a scheduled task hits your subscription usage limit, organizations with usage credits turned on can keep running scheduled tasks on metered overage. Without usage credits, additional runs are rejected until your usage window resets. Turn on usage credits at [claude.ai/settings/usage](https://claude.ai/settings/usage). On Team and Enterprise plans, an admin turns them on for the organization at [claude.ai/admin-settings/usage](https://claude.ai/admin-settings/usage).

While your subscription is paused, your scheduled tasks are put on hold and don't run. Once your subscription is active again, turn them back on.

## Where the name routines still appears

Scheduled tasks were previously called routines, and these places keep the earlier name:

* **Desktop app with a [third-party provider](/docs/en/third-party-integrations)**: in some versions, the **Routines** sidebar entry, the **New routine** button, and other labels
* **Web address**: `claude.ai/code/routines`
* **CLI**: the `/routines` alias for `/schedule`
* **API**: the `/fire` endpoint path, its beta header, its response `type`, the `<routine-fire-payload>` tag, and the [Trigger a routine through the API](https://platform.claude.com/docs/en/api/claude-code/routines-fire) reference page

## Troubleshooting

### `/schedule` returns "Unknown command"

If you submit `/schedule` when one of its requirements isn't met, you see `Unknown command: /schedule` or a message that says why the command is unavailable.

The cause is usually one of the following:

* You are authenticated with a Console API key, an [Anthropic profile or federation credential](/docs/en/authentication#anthropic-profiles-and-federation-credentials), or a cloud provider such as Amazon Bedrock, Google Cloud's Agent Platform, or Microsoft Foundry. `/schedule` requires a claude.ai subscription login. With a Console API key or a profile, and feature-flag fetching enabled, submitting `/schedule` shows `/schedule is available with Claude for Enterprise — ask your admin about migrating from API-key access`.

  If `ANTHROPIC_API_KEY` or `ANTHROPIC_AUTH_TOKEN` is set in your shell, or `apiKeyHelper` is set in `settings.json`, remove it, since it takes precedence over a claude.ai login. If you use a profile or federation credential, switch that off as well
* You are fully signed out, with no API key or other credential. With feature-flag fetching enabled, submitting `/schedule` shows `/schedule requires a claude.ai subscription. Run /login to sign in with your claude.ai account.` Before v2.1.268, a signed-out session showed the same Claude for Enterprise message as a Console API key
* You are inside a cloud session, where submitting `/schedule` answers that the command isn't available in that environment. Manage scheduled tasks from the [web UI](https://claude.ai/code/routines) instead
* Your organization's policy disables [cloud sessions](/docs/en/claude-code-on-the-web), which `/schedule` requires. In this case, submitting `/schedule` answers [`Cloud sessions are disabled by your organization's policy`](/docs/en/errors#cloud-sessions-are-disabled-by-your-organizations-policy) instead. Before v2.1.268, it returned `Unknown command: /schedule`
* An Owner [turned off scheduled tasks](#routines-are-disabled-by-your-organizations-policy) for your Team or Enterprise organization. Before v2.1.227, the command still appeared in this case, and claude.ai rejected the task when Claude tried to create or run it
* Your Enterprise organization manages your access with [custom roles](https://support.claude.com/en/articles/13930452), and none of your roles includes the scheduled tasks permission under **Remote sessions**. Ask an Owner to add it to one of your roles

If the cause is your CLI sign-in or being inside a cloud session, you can still create and manage scheduled tasks at [claude.ai/code/routines](https://claude.ai/code/routines). You need a Pro, Max, Ultra, Team, or Enterprise account there, and your organization's settings and roles must allow it.

### Scheduled tasks are off for your organization

Cloud scheduled tasks are off for your organization, and you can't change that from your local configuration. Ask your Team or Enterprise Owner whether they can turn on the **Scheduled tasks** toggle at [**Organization settings > Capabilities > Remote sessions**](https://claude.ai/admin-settings/capabilities).

### A scheduled task turned off with a usage credits notice

If a task's model [requires usage credits](/docs/en/model-config#fable-and-usage-credits) on your plan, claude.ai can skip the next run and turn the task off. On the task's [detail page](#edit-and-control-scheduled-tasks), turn the task back on to use usage credits, or change its model before you turn it on.

### Warnings under History

The following table gives the next step for warnings under **History** that begin with "The last run" or "This didn't run". The warning clears once a later run starts.

| Warning | What to do |
| :- | :- |
| "This didn't run" followed by the run's time, then "You were at the limit for tasks Claude can work on at the same time." or "Your organization was at its limit for tasks Claude can work on at the same time." | The task needs no change. Click **Run now** later, or wait for the next run |
| "The last run didn't start because its environment couldn't be found or used." | On the task's detail page, open the menu next to its name, select **Edit**, and find the [cloud environment selector](#environments-and-network-access). If it reads **Unavailable environment**, that environment was archived or is no longer available to your account, so choose another one there and save your changes. Otherwise, retry with **Run now** on the detail page, or pick another environment in the selector and save your changes |
| "The last run was blocked because it couldn't access something it needs, or your organization's policy doesn't allow it." | Check that your [GitHub access](#repositories-and-branch-permissions) covers the task's repositories. If it does, ask an [Owner](/docs/en/server-managed-settings#access-control) of your Claude organization whether a policy blocks the task |
| "The last run didn't start because of a problem that's usually temporary." | Click **Run now** to try again, or wait for the next run |
| "The last run didn't start because its repository or branch wasn't available." | Check on GitHub that each repository in the task has the [branch the run starts from](#repositories-and-branch-permissions). Also check that your [GitHub access](#repositories-and-branch-permissions) covers each repository, and reconnect GitHub if your connection expired |
| "The last run didn't start because some of its settings weren't accepted." | On the task's detail page, open the menu next to its name and select **Edit**. The dialog doesn't mark which setting wasn't accepted, so check each one there, including the task's name, prompt, model, repositories, environment, connectors, and triggers |
| "The last run stopped because a usage limit was reached." | For when the task's runs can start again after a usage limit, see [Usage and limits](#usage-and-limits) |
| "The last run failed." | Click **Run now** to try again, or wait for the next run. The failed run has no session to open |

## Related resources

* [`/loop` and in-session scheduling](/docs/en/scheduled-tasks): schedule local tasks within an open CLI session
* [Desktop scheduled tasks](/docs/en/desktop-scheduled-tasks): local scheduled tasks that run on your machine with access to local files
* [Cloud environments](/docs/en/cloud-environments): configure network access, environment variables, and setup scripts for cloud sessions
* [Projects](/docs/en/claude-projects): ongoing work Claude coordinates across parallel cloud sessions; scheduled tasks created from a project appear in its **Scheduled tasks** view
* [MCP connectors](/docs/en/mcp): connect external services like Slack, Linear, and Google Drive
* [GitHub Actions](/docs/en/github-actions): run Claude in your CI pipeline on repository events