# Run prompts on a schedule
Source: https://code.claude.com/docs/en/scheduled-tasks

Use /loop and the cron scheduling tools to run prompts repeatedly, poll for status, or set one-time reminders within a Claude Code session.

Session-scoped scheduled tasks let Claude re-run a prompt automatically on an interval within a Claude Code session. Use them to poll a deployment, babysit a PR, check back on a long-running build, or remind yourself to do something later in the session.

> [!NOTE]
>
> These cases are covered on other pages:
>
> * **Reacting to events as they happen instead of polling**: see [Channels](/docs/en/channels). Your CI can push the failure into the session directly.
> * **Keeping the session working turn after turn toward a condition rather than on an interval**: see [`/goal`](/docs/en/goal).

Tasks are session-scoped. When you resume with `--resume` or `--continue`, Claude Code restores tasks that haven't [expired](#recurring-task-expiry), except those listed under [Limitations](#limitations). For scheduling that survives independently of any session, create a [cloud scheduled task](/docs/en/routines), set up a [Desktop scheduled task](/docs/en/desktop-scheduled-tasks), or use [GitHub Actions](/docs/en/github-actions).

## Compare scheduling options

Claude Code offers three ways to schedule recurring or one-off work:

| | [Cloud](/docs/en/routines) | [Desktop](/docs/en/desktop-scheduled-tasks) | [`/loop`](/docs/en/scheduled-tasks) |
| :- | :- | :- | :- |
| Runs on | Cloud, Anthropic-managed by default | Your machine | Your machine |
| Requires machine on | No | Yes | Yes |
| Requires open session | No | No | Yes |
| Persistent across restarts | Yes | Yes | Restored on `--resume`, with [exceptions](/docs/en/scheduled-tasks#limitations) |
| Access to local files | No (fresh clone) | Yes | Yes |
| MCP servers | Connectors configured per task | [Config files](/docs/en/mcp) and connectors | Inherits from session |
| Permission prompts | [Auto mode](/docs/en/routines#permission-prompts-during-a-run) by default | Configurable per task | Inherits from session |
| Customizable schedule | Yes | Yes | Yes |
| Minimum interval | 1 hour | 1 minute when Claude sets it, [1 hour in the forms](/docs/en/desktop-scheduled-tasks#schedule-options) | 1 minute |

> [!TIP]
>
> Use **cloud tasks** for work that should run reliably without your machine. Use **Desktop tasks** when you need access to local files and tools. Use **`/loop`** for quick polling during a session.

## Run a prompt repeatedly with /loop

The `/loop` [bundled skill](/docs/en/commands) is the quickest way to run a prompt on repeat while the session stays open. Both the interval and the prompt are optional, and what you provide determines how the loop behaves.

| What you provide | Example | What happens |
| :- | :- | :- |
| Interval and prompt | `/loop 5m check the deploy` | Your prompt runs on a [fixed schedule](#run-on-a-fixed-interval) |
| Prompt only | `/loop check the deploy` | Your prompt runs at an [interval Claude chooses](#let-claude-choose-the-interval) each iteration |
| Interval only, or nothing | `/loop` | The [built-in maintenance prompt](#run-the-built-in-maintenance-prompt) runs, or your `loop.md` if one exists |

You can also pass a skill as the prompt, for example `/loop 20m /review-pr 1234`, to re-run that skill each iteration. A scheduled fire only runs skills that Claude is [allowed to invoke on its own](/docs/en/skills#control-who-invokes-a-skill). The following reach Claude as plain text instead of executing:

* Built-in commands such as `/permissions`, `/model`, or `/clear`
* Skills marked [`disable-model-invocation: true`](/docs/en/skills#frontmatter-reference), including the bundled `/verify` skill
* Skills withheld from Claude by a [`skillOverrides`](/docs/en/skills#override-skill-visibility-from-settings) setting or a `Skill` [deny rule](/docs/en/skills#restrict-claude’s-skill-access)
* [MCP prompts](/docs/en/mcp#use-mcp-prompts-as-commands) such as `/mcp__github__list_prs`

### Run on a fixed interval

When you supply an interval, Claude converts it to a cron expression, schedules the job, and confirms the cadence and job ID.

```text theme={null}
/loop 5m check if the deployment finished and tell me what happened
```

The interval can lead the prompt as a bare token like `30m`, or trail it as a clause like `every 2 hours`. Supported units are `s` for seconds, `m` for minutes, `h` for hours, and `d` for days.

Seconds are rounded up to the nearest minute since cron has one-minute granularity. Intervals that don't map to a clean cron step, such as `7m` or `90m`, are rounded to the nearest interval that does and Claude tells you what it picked.

### Let Claude choose the interval

When you omit the interval, Claude chooses one dynamically instead of running on a fixed cron schedule. After each iteration it picks a delay between one minute and one hour based on what it observed: short waits while a build is finishing or a PR is active, longer waits when nothing is pending. The chosen delay and the reason for it are printed at the end of each iteration.

The example below checks CI and review comments, with Claude waiting longer between iterations once the PR goes quiet:

```text theme={null}
/loop check whether CI passed and address any review comments
```

In a session where the [Monitor tool is available](/docs/en/tools-reference#monitor-tool), Claude may use it directly when you ask for a dynamic `/loop` schedule. Monitor runs a background script and streams each output line back, which avoids polling altogether and is often more token-efficient and responsive than re-running a prompt on an interval.

A dynamically scheduled loop appears in your [scheduled task list](#manage-scheduled-tasks), so you can ask Claude to list or cancel it. The loop [expires 30 days after it starts](#recurring-task-expiry).

> [!NOTE]
>
> Dynamically chosen intervals and the [built-in maintenance prompt](#run-the-built-in-maintenance-prompt) work on every provider, and with [feature-flag fetching](/docs/en/env-vars#features-that-need-feature-flag-fetching) turned off. On Amazon Bedrock, Claude Platform on AWS, Google Cloud's Agent Platform, and Microsoft Foundry, or with fetching turned off, both require Claude Code v2.1.248 or later.

### Run the built-in maintenance prompt

When you omit the prompt, Claude uses a built-in maintenance prompt instead of one you supply. On each iteration it works through the following, in order:

* continue any unfinished work from the conversation
* tend to the current branch's pull request: review comments, failed CI runs, merge conflicts
* run cleanup passes such as bug hunts or simplification when nothing else is pending

Each run goes through your session's [permission checks](/docs/en/permissions) before it pushes or deletes anything.

A bare `/loop` runs this prompt at a [dynamically chosen interval](#let-claude-choose-the-interval):

```text theme={null}
/loop
```

Add an interval, for example `/loop 15m`, to run it on a fixed schedule instead. To replace the built-in prompt with your own default, see [Customize the default prompt with loop.md](#customize-the-default-prompt-with-loop-md).

### Customize the default prompt with loop.md

Create a `loop.md` file to replace the [built-in maintenance prompt](#run-the-built-in-maintenance-prompt) with your own instructions. It defines a single default prompt for bare `/loop`, not a list of separate scheduled tasks, and Claude Code ignores it whenever you supply a prompt on the command line. To schedule additional prompts alongside it, use `/loop <prompt>` or [ask Claude directly](#manage-scheduled-tasks).

Claude looks for the file in two locations and uses the first one it finds.

| Path | Scope |
| :- | :- |
| `.claude/loop.md` | Project-level. Takes precedence when both files exist. |
| `~/.claude/loop.md` | User-level. Applies in any project that does not define its own. |

Write the `loop.md` file in plain Markdown, as in this example that keeps a release branch healthy:

```markdown title=".claude/loop.md" theme={null}
Check the `release/next` PR. If CI is red, pull the failing job log,
diagnose, and push a minimal fix. If new review comments have arrived,
address each one and resolve the thread. If everything is green and
quiet, say so in one line.
```

Edits to `loop.md` take effect on the next iteration, so you can refine the instructions while a loop is running. When no `loop.md` exists in either location, the loop falls back to the built-in maintenance prompt. Keep the file concise: content beyond 25,000 bytes is truncated.

### Stop a loop

* **[Self-paced loop](#let-claude-choose-the-interval)**: while the loop is waiting for its next iteration, press `Esc` on an empty prompt to stop it. You can also stop it with `Ctrl+C` while Claude is idle, except in a [background session you've attached to](#detach-without-stopping-a-loop). When you stop it, you see a `Pending wakeup cancelled` notice.
* **[Fixed-interval loop](#run-on-a-fixed-interval)**: to stop a loop such as `/loop 5m`, ask Claude to cancel it, for example `cancel the deploy check loop`. `Esc` and `Ctrl+C` don't stop it, or any task you [scheduled by asking Claude directly](#manage-scheduled-tasks). A loop you don't cancel ends [30 days after you start it](#recurring-task-expiry).

In [self-paced mode](#let-claude-choose-the-interval), Claude can also end the loop on its own once the task is complete. Claude calls the [`ScheduleWakeup` tool](/docs/en/tools-reference) with `stop: true`, which cancels the pending wakeup immediately.

A self-paced loop can also stop when an iteration ends without Claude scheduling the next one. For one extra iteration about 20 minutes later, see [`CLAUDE_CODE_LOOP_KEEPALIVE`](/docs/en/env-vars#variables).

#### Detach without stopping a loop

When you're [attached to a background session](/docs/en/agent-view#attach-to-a-session) and Claude is idle, press `Ctrl+C` twice on an empty prompt to detach. A self-paced loop waiting there for its next iteration keeps running, and that iteration starts on schedule. To stop the loop instead, press `Esc` before you detach. Detaching with `Ctrl+C` without stopping the loop requires Claude Code v2.1.295 or later.

## Set a one-time reminder

For one-shot reminders, describe what you want in natural language instead of using `/loop`. Claude schedules a single-fire task that deletes itself after running.

```text theme={null}
remind me at 3pm to push the release branch
```

```text theme={null}
in 45 minutes, check whether the integration tests passed
```

Claude pins the fire time to a specific minute and hour using a cron expression and confirms when it will fire.

## Manage session-scoped scheduled tasks

Ask Claude in natural language to list or cancel tasks, or reference the underlying tools directly.

```text theme={null}
what scheduled tasks do I have?
```

```text theme={null}
cancel the deploy check job
```

These are the underlying tools Claude uses:

| Tool | Purpose |
| :- | :- |
| `CronCreate` | Schedule a new task. Accepts a 5-field cron expression, the prompt to run, and whether it recurs or fires once. |
| `CronList` | List scheduled tasks with their IDs, schedules, [next run times](#jitter), and prompts. |
| `CronDelete` | Cancel a task by ID. |

Each scheduled task has an 8-character ID you can pass to `CronDelete`. A session can hold up to 50 scheduled tasks at once.

## How session-scoped scheduled tasks run

The scheduler checks every second for due tasks and enqueues them at low priority. A scheduled prompt fires between your turns, not while Claude is mid-response. If Claude is busy when a task comes due, the prompt waits until the current turn ends.

Tasks run in the time zone of the machine or container that runs Claude Code, so the cron expression `0 9 * * *` means 9am in that zone.

### Jitter

A scheduled task can run at a different time than its schedule says. To keep many sessions from calling the API at the same moment, Claude Code can [start a recurring task late](#how-late-a-recurring-task-runs) or [a one-shot task early](#when-a-one-shot-task-runs-early).

To see when a task is next due, read the row under Claude's `CronCreate` call in your terminal. The row shows that time after the schedule, for example `next run 10:21 AM`. To check again later, [ask Claude to list your tasks](#manage-scheduled-tasks) and look for `next run` in the rows under the `CronList` call. Next run times in these rows require Claude Code v2.1.299 or later.

#### How late a recurring task runs

Unless it runs every five minutes, a recurring task starts each run late by up to half the gap to the next run, and by at most 30 minutes. Your task is one of these three cases:

* **Evenly spaced runs**: a task with equal gaps, such as hourly, daily, or every 10 minutes, runs the same number of minutes late every time, including when the session is idle.
* **Unevenly spaced runs**: a task with uneven gaps, such as one scheduled for `:00` and `:15` each hour, can run a different number of minutes late at each.
* **Every five minutes**: a task written `*/5 * * * *` isn't delayed. A run exactly five minutes after the last one would start after a five-minute [prompt cache](/docs/en/prompt-caching#which-ttl-each-request-gets) had expired, so each run starts 15 seconds sooner.

The following table shows when each run starts for common schedules.

| Schedule | When each run starts |
| :- | :- |
| Every 5 minutes, written `*/5 * * * *`, which is what `/loop 5m` creates | 4 minutes 45 seconds after the previous run |
| Every 10 minutes | 0 to 5 minutes late |
| Every 30 minutes | 0 to 15 minutes late |
| Every hour, or less often such as daily | 0 to 30 minutes late |

For example, `7,37 * * * *` schedules a task for 7 and 37 minutes past the hour, which are 30 minutes apart, so its delay is somewhere between 0 and 15 minutes. If this task's delay is 6 minutes, it runs at 13 and 43 minutes past every hour. Changing the schedule to a different minute moves the run time, and a delay is still added on top.

#### When a one-shot task runs early

A one-shot task scheduled for `:00` or `:30` can run up to 90 seconds early. When the timing matters, schedule it for any other minute, such as `3 9 * * *`.

### When a recurring task expires

A recurring task expires 30 days after you create it. If your session is still running, the task runs one last time, then deletes itself. To keep the task going, [cancel](#manage-scheduled-tasks) and recreate it before it expires, or use [cloud scheduled tasks](/docs/en/routines) or [Desktop scheduled tasks](/docs/en/desktop-scheduled-tasks) instead.

Before v2.1.330, recurring tasks expired after 7 days. Fixed-interval loops and other recurring tasks created on those versions keep that limit.

## Cron expression reference

`CronCreate` accepts standard 5-field cron expressions: `minute hour day-of-month month day-of-week`. All fields support wildcards (`*`), single values (`5`), steps (`*/15`), ranges (`1-5`), and comma-separated lists (`1,15,30`).

| Example | Meaning |
| :- | :- |
| `*/5 * * * *` | Every 5 minutes |
| `0 * * * *` | Every hour on the hour |
| `7 * * * *` | Every hour at 7 minutes past |
| `0 9 * * *` | Every day at 9am local |
| `0 9 * * 1-5` | Weekdays at 9am local |
| `30 14 15 3 *` | March 15 at 2:30pm local |

Day-of-week uses `0` or `7` for Sunday through `6` for Saturday. Extended syntax like `L`, `W`, `?`, and name aliases such as `MON` or `JAN` is not supported.

When both day-of-month and day-of-week are constrained, a date matches if either field matches. This follows standard vixie-cron semantics.

## Disable session-scoped scheduled tasks

Set `CLAUDE_CODE_DISABLE_CRON=1` in your environment to disable the scheduler entirely. `CronCreate` and `/loop` become unavailable, and any already-scheduled tasks stop firing. While the project's `.claude/scheduled_tasks.json` file holds tasks, `CronList` and `CronDelete` stay available, so you can still ask Claude to list or cancel them. See [Environment variables](/docs/en/env-vars) for the full list of disable flags.

## Limitations

Session-scoped scheduling has inherent constraints:

* Tasks only fire while Claude Code is running and idle. Closing the terminal or letting the session exit stops them firing. [Backgrounding the session](/docs/en/agent-view#from-inside-a-session) carries `/loop` tasks over to a background session, which keeps running without a terminal.
* No catch-up for missed fires. If a task's scheduled time passes while Claude is busy on a long-running request, it fires once when Claude becomes idle, not once per missed interval.
* In a [background session](/docs/en/agent-view#from-inside-a-session), a [self-paced loop](#let-claude-choose-the-interval) stops if its next wakeup comes due while the session's process isn't running, such as after a crash. When the process starts again, the transcript shows a [notice that the wakeup won't fire](/docs/en/errors#restarted-after-its-next-loop-wakeup-was-due). To continue the loop, [reply to the session](/docs/en/agent-view#peek-and-reply) and ask Claude to keep it running.
* When you resume with `claude --resume` or `claude --continue`, Claude Code restores tasks scheduled with `CronCreate`, except [expired](#seven-day-expiry) recurring tasks and one-shot tasks whose time has passed. You also lose session-scoped tasks if you exit between turns by choosing `Exit and stop tasks`. After you resume, rerun your earlier `/loop` command to restart a [self-paced loop](#let-claude-choose-the-interval) or another loop you lost.
* A restored recurring task doesn't fire for the runs it missed while the session wasn't running. Its next run is the first one due after you resume, and [jitter](#jitter) applies to that run.
* When you resume with `claude --resume` or `claude --continue`, Claude Code doesn't restart the background Bash commands and monitors that were running when the session ended. If you still need one, ask Claude to start it again.
* With [feature-flag fetching off](/docs/en/env-vars#features-that-need-feature-flag-fetching), Claude Code stores a task you asked to keep across sessions in the project's `.claude/scheduled_tasks.json` file. When the `.claude` directory or that file is a symlink, Claude Code returns an error. To run a saved task in another folder, such as a new worktree, create it again in that folder.

For cron-driven automation that needs to run unattended:

* [Cloud scheduled tasks](/docs/en/routines): run in the cloud on a schedule, via API call, or on GitHub events
* [GitHub Actions](/docs/en/github-actions#run-on-a-schedule): use a `schedule` trigger in CI
* [Desktop scheduled tasks](/docs/en/desktop-scheduled-tasks): run locally on your machine