# Catch security issues as Claude writes code
Source: https://code.claude.com/docs/en/security-guidance

Install the security-guidance plugin to have Claude review its own code changes for vulnerabilities and fix them in the same session.

The security guidance plugin makes Claude review its own code changes for common vulnerabilities while it works and fix what it finds in the same session. The plugin catches issues such as injection, unsafe deserialization, and unsafe DOM APIs before the code reaches a pull request, reducing how much security review falls to human reviewers downstream.

Once installed, the plugin runs automatically.

The plugin is the in-session companion to [Code Review](/docs/en/code-review), which runs on pull requests. This plugin reduces what reaches the PR. Code Review catches what does. For how the plugin layers with on-demand review and CI scanning, or to scan code you already have rather than changes Claude is writing, see [How this fits with other security tools](#how-this-fits-with-other-security-tools).

## Prerequisites

* Python 3.7 or later on your `PATH`. The agentic commit review needs Python 3.10 or later, as do all model-backed reviews when Claude Code uses a third-party provider such as Amazon Bedrock or Google Cloud's Agent Platform. The plugin prefers the versioned interpreters `python3.13` through `python3.10`, then falls back to `python3`, `python`, and `py -3`
* A git repository for the directory you work in. The end-of-turn and commit reviews diff against git state and skip silently outside a repository. The per-edit pattern check works anywhere

On first run the plugin creates a virtual environment under `~/.claude/security/` and installs the Claude Agent SDK into it, which requires `pip` and network access. If that install fails, or the available Python is older than 3.10, the commit review on first-party authentication falls back to a single-shot review instead of the agentic one; on a third-party provider such as Amazon Bedrock or Google Cloud's Agent Platform the model-backed reviews need the SDK themselves, so they skip. The plugin shows a one-time notice when an older Python is the cause.

## Install the plugin

To install the plugin from the [official Anthropic marketplace](/docs/en/plugins/anthropic-marketplaces), run `claude` in your terminal, then paste this command at the Claude Code prompt:

```text theme={null}
/plugin install security-guidance@claude-plugins-official
```

In the panel that opens, select **Install for you (user scope)** so the plugin loads in every new local session you start on this machine. The install is done when you see `Plugin is now active.` To fix an install error, search for its message in [Troubleshoot plugins](/docs/en/plugins/troubleshooting).

Installing works differently in the desktop app, the VS Code extension, and cloud sessions:

* **Claude desktop app, local session**: use the **Desktop app** tab under [Install a plugin](/docs/en/plugins/install#install-a-plugin)
* **Claude desktop app, SSH session**: [install the plugin on the remote machine](/docs/en/desktop-ssh-troubleshooting#install-a-plugin-on-the-remote-machine), where the [prerequisites](#prerequisites) apply. A copy on your computer isn't always enough: the plugin's reviews are hooks, and Desktop [doesn't always send a plugin's hooks](/docs/en/desktop-ssh-troubleshooting#plugin-hooks-that-dont-run-in-an-ssh-session) to the remote machine. After the install, start a new session. To check that the plugin's reviews run there, see [Troubleshooting](#troubleshooting): the log that it names is on the remote machine.
* **VS Code extension**: install from the [**Manage plugins** dialog](/docs/en/vs-code-guide#manage-plugins)
* **Cloud sessions**: a cloud session doesn't load plugins from your user settings, as [What carries over from your setup](/docs/en/cloud-environments#what-carries-over-from-your-setup) explains. For plugins your organization distributes through managed settings, see [Manage plugins for your organization](/docs/en/plugins/org)

### Enable for your team in local sessions

To turn the plugin on in the local sessions your teammates start in the repository, declare it in the project's checked-in settings:

```json .claude/settings.json theme={null}
{
  "enabledPlugins": {
    "security-guidance@claude-plugins-official": true
  }
}
```

Each teammate also [runs `claude plugin install security-guidance@claude-plugins-official --scope project`](/docs/en/plugins/loading#enabled-in-project-settings-but-not-installed) once per clone.

Administrators can enable the plugin organization-wide by setting [`enabledPlugins`](/docs/en/settings-reference#enabledplugins) in [managed settings](/docs/en/admin-setup).

## What the plugin checks

The plugin reviews Claude's work at three points, each at a different depth:

* [On each file edit](#on-each-file-edit): a fast pattern match for risky calls, with no model call
* [At the end of each turn](#at-the-end-of-each-turn): a background model review of everything that turn changed
* [On each commit or push Claude makes](#on-each-commit-or-push-claude-makes): a deeper agentic review that reads surrounding code

You can extend each layer by [adding your own rules](#add-your-own-rules). Built-in checks cannot be removed individually, but you can [disable each layer](#disable-or-uninstall) independently.

### Checks on each file edit

When Claude writes to a file, the plugin scans the new content for known risky patterns. This is a pattern match with no model call, so it adds no usage cost.

Example pattern categories:

* Dynamic code execution: `eval(`, `new Function`, `os.system`, `child_process.exec`
* Unsafe deserialization: `pickle`
* DOM injection: `dangerouslySetInnerHTML`, `.innerHTML =`, `document.write`
* Workflow files: edits under `.github/workflows/`, which can grant repository-level permissions

The check runs after the edit lands and appends the warning to Claude's context for the next step. Each warning fires once per pattern per file per session, so repeat matches in the same file do not flood the conversation.

You can [add your own patterns](#add-custom-per-edit-patterns) to this layer with a `security-patterns.yaml` file.

### Checks at the end of each turn

A turn is one round of Claude responding: you send a message, Claude works and replies, and the turn ends. After each turn, the plugin computes a git diff of everything that changed in the working tree during the turn, including changes from Claude's edit tools, Bash commands, and subagents, and sends it to a separate Claude review focused on security. The review runs in the background, so Claude's reply is not delayed. If the review finds issues, Claude is re-prompted with the findings and addresses them as a follow-up.

This catches issues a string match cannot, such as:

* Authorization bypass
* Insecure direct object references
* Injection
* Server-side request forgery
* Weak cryptography

You see both the finding and Claude's resolution directly in your session. The review covers up to 30 changed files per turn and fires at most three times in a row before yielding back to you.

### Checks on each commit or push Claude makes

When Claude runs `git commit` or `git push` through its Bash tool, the plugin runs a deeper agentic review of the change in the background. This review reads surrounding code, including callers, sanitizers, and related files, to decide whether a finding is real before reporting it. The extra context keeps false positives low on patterns that look dangerous in isolation but are safe in your codebase.

This layer fires only on commits and pushes Claude makes through its Bash tool. Commits you run from your own shell, including the `!` shell escape inside a session, are not reviewed. Commit and push reviews are capped at 20 per rolling hour. If the commit review's findings duplicate what the end-of-turn review already reported, Claude is not re-prompted, so a clean commit produces no visible output from this layer.

### Review independence and limits

The plugin does not ask the same Claude instance that wrote the code to grade itself. The per-edit check is a deterministic string match with no model involved. The end-of-turn and commit reviews run as a separate Claude call with a fresh context and a security-focused prompt: the reviewer starts from the diff, has no investment in the original approach, and is instructed only to find problems.

None of the layers block writes or commits. Findings reach the writing Claude as instructions, Claude addresses them in the conversation, and the review model can miss issues. Treat the plugin as one layer of defense in depth, not a complete security solution. See [How this fits with other security tools](#how-this-fits-with-other-security-tools).

## Add your own rules

The plugin has two extension points: a Markdown guidance file for the model-backed reviews, and a YAML or JSON patterns file for the per-edit string match. Both are additive. You can add checks but cannot disable built-in ones from these files.

### Add guidance for the model-backed reviews

Create `.claude/claude-security-guidance.md` in your project and describe your threat model and review checklist in plain language. The model-backed reviews load it as additional context alongside the built-in vulnerability checklist.

The following example is for a web service with role-gated admin routes and a customer-data logging policy:

```markdown .claude/claude-security-guidance.md theme={null}
# Security guidance for this repo

- Do not log `customer_id` or `account_number` at INFO level or above.
- All routes under `/admin` must call `require_role("admin")` before any database read.
- Use `crypto.timingSafeEqual` for token comparison instead of `===`.
```

These rules are guidance for the reviewer, not deterministic guardrails. The plugin surfaces violations as findings for Claude to fix, but it does not block writes or guarantee every violation is caught. The guidance is additive only: a rule that says to ignore a vulnerability class does not suppress those findings. For hard enforcement, pair the plugin with a [hook that blocks the edit](/docs/en/hooks-guide#block-edits-to-protected-files) or a CI check.

### Add custom per-edit patterns

Create `.claude/security-patterns.yaml` to add regex or substring rules to the [per-edit pattern check](#on-each-file-edit). These run as deterministic string matches alongside the built-in patterns:

```yaml .claude/security-patterns.yaml theme={null}
patterns:
  - rule_name: internal_api_key
    substrings: ["sk_live_", "AKIA"]
    reminder: "Hardcoded API key prefix. Load credentials from the secret manager."
  - rule_name: tenant_unfiltered_query
    regex: "\\.objects\\.all\\(\\)"
    paths: ["**/src/tenants/**"]
    reminder: "Multi-tenant code must filter by org_id."
```

| Field | Type | Description |
| :- | :- | :- |
| `rule_name` | string | Identifier shown in the warning |
| `reminder` | string | Warning text appended to Claude's context, capped at 1 KB |
| `regex` | string | Python regex matched against the edited content |
| `substrings` | list | Literal substrings; provide this or `regex` |
| `paths` | list | Optional glob patterns; the rule applies only to matching files. Globs match against the full file path, so prefix project-relative patterns with `**/` |
| `exclude_paths` | list | Optional glob patterns to skip; same matching as `paths` |

The plugin also reads `.claude/security-patterns.yml` and `.claude/security-patterns.json` with the same schema. JSON works on any Python install. The YAML forms require PyYAML to be importable, which the plugin does not install for you. The plugin loads up to 50 custom rules and skips regexes that look prone to catastrophic backtracking.

### Rule file lookup locations

The plugin looks for `claude-security-guidance.md` and `security-patterns.yaml` in the same locations, independently of how the plugin was enabled:

| Scope | Path | Notes |
| :- | :- | :- |
| User | `~/.claude/claude-security-guidance.md` | Applies to every project on your machine |
| Project | `.claude/claude-security-guidance.md` | Checked in with the repository |
| Project local | `.claude/claude-security-guidance.local.md` | For personal overrides; add it to your `.gitignore` |

The plugin loads all locations that exist and concatenates them, with a combined cap of 8 KB for the guidance file. Administrators can distribute organization-wide rules by pushing the user-scope file to `~/.claude/` through device management. The same paths apply to `security-patterns.yaml`.

## Usage cost

The [per-edit pattern check](#on-each-file-edit) makes no model call and adds no cost. The [end-of-turn](#at-the-end-of-each-turn) and [commit](#on-each-commit-or-push-claude-makes) reviews each spend additional model usage that counts toward your [usage](/docs/en/costs) like any other Claude request. The commit review is agentic and may take several model turns per commit. Expect roughly one review call per turn that changes files and one deeper review per commit, both subject to the caps above.

By default, both reviews run on a Claude Opus model. Set `SECURITY_REVIEW_MODEL` to choose a different model for the end-of-turn review and `SG_AGENTIC_MODEL` for the commit review.

The plugin is available on all plans.

## Disable or uninstall

To turn off individual layers while keeping the rest, set the matching environment variable:

| Variable | Effect |
| :- | :- |
| `ENABLE_PATTERN_RULES=0` | Disable the [per-edit pattern check](#on-each-file-edit) |
| `ENABLE_STOP_REVIEW=0` | Disable the [end-of-turn diff review](#at-the-end-of-each-turn) |
| `ENABLE_COMMIT_REVIEW=0` | Disable the [commit and push review](#on-each-commit-or-push-claude-makes) |
| `ENABLE_CODE_SECURITY_REVIEW=0` | Disable all model-backed reviews at once |
| `SECURITY_GUIDANCE_DISABLE=1` | Disable the plugin entirely without uninstalling |

To pause the plugin in your user scope:

```text theme={null}
/plugin disable security-guidance@claude-plugins-official
```

To remove it from your user scope:

```text theme={null}
/plugin uninstall security-guidance@claude-plugins-official
```

If the plugin was enabled through a project's `.claude/settings.json`, uninstalling it from `/plugin` writes an override to your `.claude/settings.local.json` rather than editing the checked-in file. The plugin stays off for you while teammates are unaffected. The same dialog also offers to uninstall the plugin for everyone by removing it from the shared `.claude/settings.json`. If it was enabled through [managed settings](/docs/en/admin-setup), `/plugin` refuses **Disable plugin** and **Uninstall**.

## How the plugin integrates with Claude Code

The plugin is built entirely on [hooks](/docs/en/hooks), the mechanism for running your own code at specific points in Claude's loop. It registers:

| Hook event | Purpose |
| :- | :- |
| `SessionStart` | Bootstrap the plugin's Python environment |
| `UserPromptSubmit` | Capture the working-tree baseline that the end-of-turn review diffs against |
| `PostToolUse` on `Edit`, `Write`, and `NotebookEdit` | Per-edit pattern match |
| `Stop` | End-of-turn diff review, run in the background |
| `PostToolUse` on `Bash`, filtered to `git commit` and `git push` | Commit and push review, run in the background |

If you build your own hooks, the [plugin's source](https://github.com/anthropics/claude-plugins-official/tree/main/plugins/security-guidance) is a working example of running a separate model call from a hook and feeding the result back to the session.

## How this fits with other security tools

The plugin is one layer in a defense-in-depth approach. It catches issues earliest, while code is still in the editor, but it is not a guarantee and does not replace later checks. A typical stack:

| Stage | Tool | What it covers |
| :- | :- | :- |
| In session | Security guidance plugin | Common vulnerabilities in code Claude writes, fixed in the same session |
| On demand, single pass | [`/security-review`](/docs/en/commands#all-commands) | One-time security pass on the current branch, run when you ask |
| On demand, deep scan | [Claude Security plugin](/docs/en/claude-security) | Multi-agent vulnerability scan of a repository or diff, with independently reviewed findings and patches |
| On pull request | [Code Review](/docs/en/code-review), Team and Enterprise plans | Multi-agent correctness and security review with full codebase context |
| In CI | Your existing static analysis and dependency scanners | Language-specific rules, supply-chain checks, and policy enforcement the plugin does not attempt |

To find security issues in code you already have, rather than in changes Claude is writing, ask Claude in a session to review a specific file or directory for vulnerabilities, or use the [Claude Security plugin](/docs/en/claude-security) for a deeper multi-agent scan of the whole repository; [`/security-review`](/docs/en/commands#all-commands) covers only the changes on your current branch. Either way, the review reads the source code in your checkout, not a running site or deployed service.

## Troubleshooting

The plugin writes runtime diagnostics to `~/.claude/security/log.txt`. Check there first if reviews are not appearing.

Common reasons a review layer skips:

* The directory is not a git repository: the end-of-turn and commit reviews require git state and skip outside a repository
* The session has no Anthropic authentication and no third-party provider configured: the model-backed reviews skip and only the per-edit pattern check runs
* A `security-patterns.yaml` file is present but PyYAML is not importable: the file is ignored. Use `security-patterns.json` instead

## Related resources

To go deeper on the pieces this page touches:

* [Code Review](/docs/en/code-review): set up the PR-time multi-agent review
* [Automate actions with hooks](/docs/en/hooks-guide): build your own checks at the same lifecycle points
* [Find plugins in the official marketplace](/docs/en/plugins/anthropic-marketplaces#find-plugins-in-the-official-marketplace): where to browse the other official plugins