# Manage sessions
Source: https://code.claude.com/docs/en/sessions

Name, resume, branch, and switch between Claude Code conversations. Covers `--continue`, `--resume`, `--from-pr`, the `/resume` picker, session naming, exporting transcripts, and where transcripts are stored.

A [session](/docs/en/glossary#session) is a saved conversation tied to a project directory. Claude Code stores it locally as you work, so you can resume where you left off, branch to try a different approach, or switch between tasks.

The VS Code extension [shares the CLI's conversation history](/docs/en/vs-code-settings#continue-a-conversation-in-the-cli), and the [desktop app](/docs/en/desktop#work-in-parallel-with-sessions) can [resume a CLI session](/docs/en/desktop#coming-from-the-cli). This page covers the CLI. For cloud sessions, see [Use Claude Code in the cloud](/docs/en/claude-code-on-the-web).

## Resume a session

Sessions are saved continuously to [local transcript files](#export-and-locate-session-data) as you work, so you can return to one after exiting or running `/clear`. Use these entry points:

| Command | What it does |
| :- | :- |
| `claude --continue` | Reopens the most recent session in the current directory |
| `claude --resume` | Opens the [session picker](#use-the-session-picker) |
| `claude --resume <name>` | Resumes the named session directly |
| `claude --resume <session-id>` | Resumes the [session with that ID](#resume-by-session-id-or-name) |
| `claude --resume <transcript-path>` | Resumes the session stored in the `.jsonl` [transcript file](#where-transcripts-are-stored) at that absolute path |
| `claude --from-pr <number>` | Opens the session picker filtered to sessions linked to that pull request |
| `/resume` | Switches to a different session from inside an active session |

### Resume a running background session

When the conversation you resume with `claude --resume` or `/resume` belongs to a [background session](/docs/en/agent-view) that is still running, Claude Code opens the running session itself. With `--bg` on the command line, the resume is a [background dispatch](/docs/en/agent-view#from-your-shell) instead. Before v2.1.285, Claude Code refused and told you to open the session with `claude attach <id>`, or to stop it with `claude stop <id>` first.

* **From your shell**: `claude --resume <session>` runs [`claude attach`](/docs/en/agent-view#attach-to-a-session) on that session in the same terminal instead of loading the transcript itself. A prompt you pass on the command line, as in `claude --resume <session> "check the tests too"`, goes to the session as its next turn first, and Claude Code prints `Sent your prompt to the background session (<id>); opening it…` before attaching. `claude -p --resume <session> "prompt"` typed at a terminal does the same, so `-p` doesn't keep that run non-interactive.

  Claude Code doesn't open the session when the command line has any of these:

  * Piped or redirected input or output
  * Flags that configure the session, such as `--permission-mode`, `--model`, or `--settings`
  * Flags that read the output, such as `--output-format json` or `--json-schema`
  * Flags that limit or rewind the run, such as `--max-turns` or `--max-budget-usd`

  With any of these, or when [agent view is turned off](/docs/en/agent-view#turn-off-agent-view), Claude Code sends nothing, prints how to open or stop the running session, and exits with status 1. Add `--fork-session` to resume a copy of the conversation instead. If agent view is on, you can continue the conversation itself with your flags applied: run `claude stop <id>` and then repeat the command.

  A prompt that starts with `/` or `!` isn't sent, and neither is any prompt while the session waits on your answer to a question. In both cases Claude Code doesn't open the session, and the message includes `Your prompt was not sent to it` with the reason.
* **From inside a session**: `/resume` moves your current conversation to the background and attaches this terminal to the running session, printing `Opening "<title>", running in the background (<id>)`. Press `←` on an empty prompt to return to agent view, which also lists the conversation you left.

  When the current conversation can't move to the background, `/resume` prints how to open or stop the running session instead. For example, this happens when you're already attached to a background session or session persistence is off.

### What a resumed session restores

When Claude Code loads a conversation from its transcript, the resumed session restores the conversation along with the state saved in it:

* Conversation history: the messages, tool calls, and results. If the session was [compacted](/docs/en/context-window#what-survives-compaction), Claude continues with the last compaction's summary, the messages that compaction left unsummarized, and every message since.
* Model: with `claude --resume` or `--continue`, the session continues on the model it was using, except in the cases in [Which model a resumed session uses](/docs/en/model-config#which-model-a-resumed-session-uses).
* Permission mode: if you resume from a terminal with `claude --continue`, `claude --resume <session-id>`, or `claude --resume <name>` when the name matches one session, without `-p`, Claude Code restores the permission mode the session was in, except in the cases in [permission mode on resume](#permission-mode-on-resume), which also covers the session picker, `/resume`, and resuming with `claude -p`. Pass `--permission-mode` or `--dangerously-skip-permissions` to override the restored mode.
* Active goal: a [goal](/docs/en/goal#resume-with-an-active-goal) that was still active when the session ended carries over.
* Session-scoped scheduled tasks: restored, with [exceptions](/docs/en/scheduled-tasks#limitations). Background Bash and monitor tasks aren't restored.
* Background work: a [background subagent](/docs/en/sub-agents#run-subagents-in-foreground-or-background), background Bash command, or [workflow](/docs/en/workflows) that ended with the previous process shows up in the resumed transcript as a note that it didn't finish.

#### Flags to pass again when you resume

> [!NOTE]
>
> Don't repeat launch flags when you reopen a [background session](/docs/en/agent-view#what-persists-across-restarts) while it runs, or when you resume it by full session ID with `--bg` after it stops.

For any other `claude --continue` or `claude --resume`, pass [flags](/docs/en/cli-reference#cli-flags) such as these again, because Claude Code doesn't restore them:

* **MCP servers**: `--mcp-config`
* **Plugins**: `--plugin-dir`
* **Directories**: `--add-dir`, as in `claude --continue --add-dir ../shared`. Use `--add-dir` for directories you added with `/add-dir` too.
* **Extra settings**: `--settings`
* **Fallback models**: `--fallback-model`
* **Tool access**: `--tools`, `--allowedTools`, `--disallowedTools`

For `--system-prompt` and `--append-system-prompt`, see [System prompt flags in resumed conversations](/docs/en/cli-reference#system-prompt-flags-in-resumed-conversations).

#### Permission mode on resume

Which permission mode Claude Code starts a resumed session in depends on how you resume. The cases below apply when Claude Code loads the conversation from its transcript; when you [open a background session that is still running](#resume-a-running-background-session) instead, that session keeps the permission mode it is in.

* Terminal: `claude --continue`, `claude --resume <session-id>`, or `claude --resume <name>` when the name matches one session, without `-p`. Claude Code restores the permission mode the session was in, except in the cases in the table. Pass `--permission-mode` or `--dangerously-skip-permissions` to override the restored mode.
* Non-interactive: `claude -p --resume` or `claude -p --continue`. Claude Code starts the run in the permission mode a new `claude -p` run would start in, except that a session that ended in plan mode resumes in plan mode under the [conditions below](#resume-in-plan-mode-with-p).
* VS Code: the extension's chat panel. The table covers only a conversation that ended in plan mode; for the rest, see [resume past conversations](/docs/en/vs-code-guide#resume-past-conversations).
* Session picker at launch: a session you select from the [session picker](#use-the-session-picker), whether you opened it with `claude --resume` alone, `claude --from-pr`, or a name that matches more than one session. Claude Code starts the session in the permission mode it would start a new session in from the same command line, except that a session that ended in plan mode resumes in plan mode. If you pass `--permission-mode`, `--dangerously-skip-permissions`, or `--fork-session`, Claude Code doesn't restore plan mode. No other stored permission mode is restored.
* `/resume` inside a session, with or without an argument: the conversation you switch to continues in the permission mode your current session is in, except that a conversation that ended in plan mode resumes in plan mode, even if you launched Claude Code with `--permission-mode` or `--dangerously-skip-permissions`. If that conversation was already open earlier in this run of Claude Code, such as the conversation you started in or one you left with `/clear` or `/resume`, it continues in your current permission mode instead.

If plan mode doesn't come back when you resume from the command line or with `/resume`, also check for these causes:

* A [deny rule](/docs/en/permissions#manage-permissions) removes the [`ExitPlanMode`](/docs/en/tools-reference) tool
* The [`permissions.denyInsteadOfPrompting`](/docs/en/settings-reference#permissions-denyinsteadofprompting) setting is on

Restoring plan mode on the non-interactive and VS Code paths requires Claude Code v2.1.246 or later. Each row names the permission mode the session ended in, which of the terminal, non-interactive, and VS Code paths you resume it by, and the permission mode Claude Code starts the resumed session in.

| Session ended in | How you resume | Permission mode after you resume |
| :- | :- | :- |
| `bypassPermissions` | Terminal | The permission mode a new session would start in. To [bypass permissions](/docs/en/permission-modes#skip-all-checks-with-bypasspermissions-mode) again, enable it at launch with one of its launch flags or `permissions.defaultMode: "bypassPermissions"` in [user, `--settings`, or managed settings](/docs/en/settings-reference#permissions-defaultmode) |
| `plan` | Terminal | Plan mode. With `--fork-session`, the permission mode a new session would start in |
| `plan` | Terminal, when a deny rule removes `ExitPlanMode` or `permissions.denyInsteadOfPrompting` is on | The permission mode a new session would start in |
| `auto` | Terminal | `auto`, only when your account still meets the [auto mode requirements](/docs/en/permission-modes#eliminate-prompts-with-auto-mode) |
| Manual | Terminal | Manual when a new session would start in auto mode from the [built-in default](/docs/en/permission-modes#which-mode-a-session-starts-in). When a `defaultMode` from a settings file [takes effect](/docs/en/permission-modes#which-mode-a-session-starts-in), Claude Code starts the resumed session in that mode instead |
| `plan` | Non-interactive, under the [conditions below](#resume-in-plan-mode-with-p) | Plan mode |
| Any mode | Non-interactive, in any other case | The permission mode a new `claude -p` run would start in |
| `plan` | VS Code | Plan mode, with [the exceptions for VS Code](/docs/en/vs-code-troubleshooting#plan-mode-is-off-after-you-resume) |

##### Resume in plan mode with `-p`

A `claude -p --resume` or `claude -p --continue` run resumes in plan mode only when all of these conditions hold:

* You pass [`--permission-prompt-tool`](/docs/en/cli-reference#cli-flags) and don't pass [`--permission-prompts none`](/docs/en/headless#turn-off-permission-prompts-in-unattended-runs), so that Claude Code can present the plan for approval
* [`permissions.denyInsteadOfPrompting`](/docs/en/settings-reference#permissions-denyinsteadofprompting) isn't on
* You don't pass `--permission-mode` or `--dangerously-skip-permissions`
* You don't pass `--fork-session`
* The run isn't started through [channels](/docs/en/channels)
* No [deny rule](/docs/en/permissions#manage-permissions) removes the `ExitPlanMode` tool

### The "Resume this conversation?" dialog

If you see the "Resume this conversation?" dialog when resuming a session, its estimate is the share of your 5-hour usage limit that the saved conversation alone would use. The estimate doesn't count what you've already used.

On Pro, Max, and Ultra plans, the dialog can appear when you resume a long conversation [after a long break](/docs/en/prompt-caching#resuming-a-session) or on a different model. You use the estimated share when you type or send your first message after **Resume**. Choose by whether your next task still needs the saved conversation:

* **Resume**: keep working in the saved conversation.
* **Start a new conversation**: switch to work that doesn't need the saved conversation. To reopen it later, run [`/resume`](#use-the-session-picker) at the prompt. The estimate doesn't apply to your first message in the new conversation. If the option says that Claude can look up this conversation, you can still refer to earlier work in the new conversation.

> [!NOTE]
>
> If you see a different dialog with a **Resume from summary** option, select that option to use less of your limit by continuing from a saved [background summary](/docs/en/settings-reference#precomputecompactionenabled). If you select **Don't ask again** in that dialog, you also turn off the "Resume this conversation?" dialog.

### Answer the "This session belongs to another account" dialog

If you see "This session belongs to another account", "This session belongs to another organization", or "This session belongs to another workspace", your sign-in changed after the conversation started. If you stay on your current sign-in, that account receives the conversation's history, including files Claude read.

Choose a sign-in from the options the dialog offers:

* **The original sign-in**: select **Change login** and log in to the account and organization in the **Started as** row.
* **Your current sign-in**: to work in a copy of the conversation, select **Copy to … and continue**. To keep working in the original conversation, select **Continue, and don't ask again**.

If you select **Continue, and don't ask again**, your other sessions from the original sign-in can also share their history with your current account, with no dialog. To see the dialog again, remove the `approvedAccountMoves` key from [`~/.claude.json`](/docs/en/claude-directory#ce-claude-json).

### Where the session picker looks

Claude Code stores sessions per project directory. By default the session picker shows:

* Sessions from the current worktree, including [background sessions](/docs/en/agent-view), which are marked `bg` in the list
* Sessions started elsewhere that added the current directory with `/add-dir`

Use `Ctrl+W` to widen to all worktrees of the repository or `Ctrl+A` to widen to every project on this machine.

If you start an interactive session inside another one, such as in a terminal window that Claude opened, you won't see it in the picker in terminals you opened yourself. `claude --continue` skips it there too.

* **To resume the session**: run `claude --resume <session-id>` with the ID from its [transcript file](#where-transcripts-are-stored) name. If the session [wasn't saved](/docs/en/errors#transcript-saving-is-off-child-session-marker), you can't resume it.
* **To see your next session in the picker**: set [`CLAUDE_CODE_FORCE_SESSION_PERSISTENCE=1`](/docs/en/env-vars) when you start it. Sessions in a tmux server that Claude started already appear in the picker.

#### `/loop`, `-p`, Agent SDK, and background sessions

Sessions whose first prompt was a [`/loop`](/docs/en/scheduled-tasks#run-a-prompt-repeatedly-with-%2Floop) command don't appear in the picker, and `claude --continue` skips them too.

Claude Code leaves sessions created with [`claude -p`](/docs/en/headless) or the [Agent SDK](/docs/en/agent-sdk/overview) out of the session picker and out of `claude --continue`. You can still resume one by passing its session ID to `claude --resume <session-id>`. When you run [`claude -p --continue`](/docs/en/headless#continue-conversations), Claude Code includes `-p`, SDK, and `/loop` sessions.

`claude --continue` opens a [background session](/docs/en/agent-view) that has finished, but not one that is still running; opening finished background sessions requires Claude Code v2.1.257 or later. If your most recent conversation is one you [moved to the background](/docs/en/agent-view#send-the-session-to-the-background) and it is still running there, Claude Code exits with `Your most recent conversation is running in the background` and that session's ID. Attach to the session from [`claude agents`](/docs/en/agent-view#attach-to-a-session), or run `claude --resume` to pick another one.

#### Sessions in other worktrees and projects

When you select a session from another worktree of the same repository, Claude Code resumes it in place; when the session's own worktree no longer exists, Claude Code [resumes it in your current directory](/docs/en/worktrees#resume-a-worktree-session). When you select a session from an unrelated project, Claude Code copies a `cd` and resume command to your clipboard instead. If that project's directory no longer exists, Claude Code resumes the session in your current directory rather than copying a `cd` command that would fail.

Moving a session with [`/cd`](/docs/en/commands) relocates it to the new directory's project storage, so it appears in that directory's picker afterward.

#### Resume by session ID or name

You can run `claude --resume <session-id>` from any directory, so you can resume a session that started elsewhere or moved with [`/cd`](/docs/en/commands). Claude Code looks for the ID in this order:

1. The current project directory and its git worktrees
2. Every other project on this machine

The cross-project search resolves the ID only when exactly one other project holds a transcript with messages for it, so a hand-copied duplicate makes Claude Code report not-found rather than resume an arbitrary copy. If no stored session matches the ID, Claude Code reports `No conversation found with session ID: <session-id>`.

Resuming by name resolves across the current repository and its worktrees. Both forms look for an exact match and resume it directly even if it lives in a different worktree:

| Command | Exact match | Ambiguous name |
| :- | :- | :- |
| `claude --resume <name>` | Resumes directly | Opens the session picker with the name pre-filled as a search term |
| `/resume <name>` | Resumes directly | Reports an error; run `/resume` with no argument to open the session picker |

## Name your sessions

Give sessions descriptive names so they're findable in the session picker and resumable by name. This matters most when you're working on several tasks in parallel.

| When | How to set the name |
| :- | :- |
| At startup | `claude -n auth-refactor` |
| During a session | `/rename auth-refactor`. The name also appears on the prompt bar |
| From the session picker | Highlight a session and press `Ctrl+R` |
| On plan accept | Accepting a plan in [plan mode](/docs/en/permission-modes#analyze-before-you-edit-with-plan-mode) gives the session a generated title based on the plan unless you've already named it |
| From claude.ai or the Claude app | Rename a [Remote Control session](/docs/en/remote-control#connect-from-another-device); Claude Code applies the same name in the CLI. Requires Claude Code v2.1.221 or later |
| From the desktop app | Rename a session in the [desktop app](/docs/en/desktop#organize-and-find-sessions) |

Once you name a session through a CLI route or from claude.ai, return to it with `claude --resume <name>` or `/resume <name>`; a desktop-app session resumes in the [desktop app](/docs/en/desktop#work-in-parallel-with-sessions).

Sessions you don't name still get two labels that Claude Code assigns. Only the generated title works as a resume handle:

* Default display name: the working directory's name plus a two-character suffix, for example `my-app-3f`, given to an interactive session when it starts. You see that name in listings of running sessions, such as [`claude agents --json`](/docs/en/agent-view#list-sessions-as-json) output, until a name you set or a generated title replaces it. Before v2.1.341, the default display name stays until you name the session or accept a plan.

  In v2.1.349 or later with Remote Control on, you see an untitled session listed under the name that claude.ai and the Claude app show, such as `mac-quiet-otter`.

* Generated title: if you don't name a session, Claude Code generates a session title for it. The title is a short summary of your first prompt, written by a background request to the small/fast model, normally a Haiku-class model. A `claude -p` run you start directly from a shell or script doesn't get one.

  If you set [`CLAUDE_CODE_DISABLE_TERMINAL_TITLE`](/docs/en/env-vars#variables) to `1`, terminal and Agent SDK sessions don't get this title.

  Accepting a plan replaces the generated title with a title based on the plan. You can pass either title to `claude --resume` or `/resume`, and Claude Code resolves it the same way as a name you set.

## Use the session picker

Run `/resume` inside a session, or `claude --resume` with no arguments, to open the interactive session picker. Use these keyboard shortcuts to navigate, search, and widen the list:

| Shortcut | Action |
| :- | :- |
| `↑` / `↓` or `k` / `j` | Navigate between sessions |
| `Enter` | Resume the highlighted session |
| `Space` | Preview the session content. `Ctrl+V` also works on terminals that don't capture it as paste |
| `Ctrl+R` | Rename the highlighted session |
| `/` or any printable character other than `Space`, `j`, or `k` | Enter search mode and filter sessions. Paste a GitHub, GitHub Enterprise, GitLab, or Bitbucket pull or merge request URL to find the session that created it |
| `Ctrl+A` | Show sessions from all projects on this machine. Press again to return to the current repository |
| `Ctrl+W` | Show sessions from all worktrees of the current repository. Press again to return to the current worktree. Only shown in multi-worktree repositories |
| `Ctrl+B` | Filter to sessions from the current git branch. Press again to show all branches |
| `Ctrl+E` | [Archive or unarchive](#archive-a-session) the highlighted session, if the keyboard hints show `ctrl+e` |
| `Ctrl+S` | Show or hide [archived sessions](#archive-a-session), if the keyboard hints show `ctrl+s` |
| `Esc` | Exit the session picker or search mode |

Each session's row is labeled with the first of these that exists: the name you set, the AI-generated session title, a conversation summary, or one of your prompts.

Sessions created with `/branch` or `--fork-session` get their own session IDs and appear as separate rows.

### Archive a session

You can archive a session to hide it from the [session picker](#use-the-session-picker) if you see `ctrl+e` in the picker's keyboard hints:

* **Archive a session**: highlight it and press `Ctrl+E`.
* **Bring a session back**: press `Ctrl+S` to show archived sessions, then highlight the session and press `Ctrl+E`.

With [feature-flag fetching](/docs/en/env-vars#features-that-need-feature-flag-fetching) on, `claude --continue` skips a session you archive from the picker until you bring it back or send it a message. Claude Code still deletes the archived session's transcript under the [retention sweep rules](/docs/en/claude-directory#cleaned-up-automatically).

## Branch a session

Branching creates a copy of the conversation so far and switches you into it, leaving the original intact. Use it to try a different approach without losing the path you were on.

From inside a session, run `/branch` with an optional name:

```text theme={null}
/branch try-streaming-approach
```

If you omit the name, Claude Code names the new branch after the first prompt in the conversation.

From the command line, combine `--continue` or `--resume` with `--fork-session`:

```bash theme={null}
claude --continue --fork-session
```

The `/branch` confirmation prints two session IDs: the new branch you are now in and the original. The original is unchanged on disk and remains in the session picker; return to it with `/resume <original-name>` or by passing its ID to `/resume`.

`/branch` copies the transcript and switches the running Claude Code process to write to it. That distinction determines what the branch inherits:

| State | After `/branch` |
| :- | :- |
| Conversation history | Copied into the branch up to the point you ran `/branch` |
| "Allow for this session" permission grants | Carried over; the branch runs in the same process, so your existing grants still apply. If you fork into a separate process with `--fork-session`, the new process starts without them and you re-approve there |
| In-flight [background subagents](/docs/en/sub-agents#run-subagents-in-foreground-or-background) and [background Bash commands](/docs/en/interactive-mode#background-bash-commands) | Keep running. Their output appears in the new branch you switched into, not in the original session |
| [Remote Control](/docs/en/remote-control) connection | Stays connected. A phone or browser connected to the session follows you into the branch and keeps receiving new messages there |

If you resume the same session in two terminals or two `claude -p` runs at the same time, both write to one transcript. When you resume that session later, messages from one of them can be missing. To keep both conversations, add `--fork-session` to each `claude` command. For checkpoint-based rewind within a single session, see [Checkpointing](/docs/en/checkpointing).

## Manage context within a session

These commands control what's in the context window without leaving the session:

* **`/clear`**: start fresh with an empty context. Claude Code saves the previous session; resume it with `/resume`, or, in the same Claude Code process, from [the rewind menu's previous-session entry](/docs/en/checkpointing#rewind-past-a-cleared-conversation). With no argument, the new session keeps a name you set with `--name` or `/rename`, but not an AI-generated session title. To name the session you're leaving instead, pass the name, as in `/clear release-prep`; the new session then starts unnamed
* **`/compact [instructions]`**: replace history with a summary, optionally focused on what you specify
* **`/context`**: show what is currently consuming context

For how compaction interacts with CLAUDE.md, skills, and rules, see the [context window guide](/docs/en/context-window#what-survives-compaction). For strategies on when to clear versus compact, see [Best practices](/docs/en/best-practices#keep-cost-and-context-down).

## Export and locate session data

Run `/export` to open a menu that lets you copy the current conversation to your clipboard or save it as a plain-text file. Pass a filename to skip the menu and write directly to that file. On v2.1.327 or later, that file can't already exist.

### Access conversations from scripts

`/export` produces a rendered transcript for a person to read. The interfaces below produce structured data for a script to parse: a JSON result from a run, the path to a session's transcript file, or a live stream of events. Pick by what triggers the script:

* **Run Claude once and capture the result**: invoke `claude -p` with [`--output-format json` or `stream-json`](/docs/en/headless#get-structured-output) to capture the result, session ID, usage, and cost of a non-interactive run as structured JSON.
* **Ask an existing session a question**: pass a session ID to [`claude -p --resume`](/docs/en/headless#continue-conversations) to send a follow-up prompt, such as a summary request, and capture the structured response.
* **React to session events**: read the `transcript_path` field that [hooks](/docs/en/hooks#common-input-fields) and [status line commands](/docs/en/statusline#available-data) receive as input. A `SessionEnd` hook can archive the transcript when a session ends.
* **Embed Claude in a TypeScript or Python app**: use the [Agent SDK](/docs/en/agent-sdk/overview) to receive each message programmatically.

The example below uses the second interface. It sends a follow-up prompt to an existing session and reads the answer with `jq`:

```bash theme={null}
claude -p --resume <session-id> --output-format json "summarize what we changed" | jq -r '.result'
```

### Where transcripts are stored

By default, Claude Code stores transcripts as JSONL at `~/.claude/projects/<project>/<session-id>.jsonl`, where `<project>` is your working directory path with non-alphanumeric characters replaced by `-`. For a working directory whose converted name exceeds 200 characters, Claude Code truncates the name to 200 characters and appends a hash of the full path, so the directory name stays within filesystem limits.

Each line is a JSON object: a message, a tool use or result, a record of a request Claude Code sent the model, or a metadata entry. The entry format is internal to Claude Code and changes between versions, so scripts that parse these files directly can break on any release. To build on session data, use `/export` or the [script interfaces](#access-conversations-from-scripts) instead.

The location, retention, and write behavior are configurable:

| To | Set | Where |
| - | - | - |
| Move storage off `~/.claude` | [`CLAUDE_CONFIG_DIR`](/docs/en/env-vars) | Environment variable |
| [Name the `<project>` directory yourself](#name-the-project-directory-yourself) | [`CLAUDE_CODE_PROJECT_DIR_NAME`](/docs/en/env-vars) | Environment variable |
| Change the 30-day retention | [`cleanupPeriodDays`](/docs/en/settings-reference#cleanupperioddays) | `settings.json` |
| Set an age limit for [transcripts from Claude Desktop's Code tab](/docs/en/claude-directory#code-tab-transcript-retention) | [`desktopSessionCleanupPeriodDays`](/docs/en/settings-reference#desktopsessioncleanupperioddays) | User or managed settings |
| Limit how large a `-p` or Agent SDK session's transcript file grows | [`CLAUDE_CODE_TRANSCRIPT_LOCAL_GC`](/docs/en/env-vars) | Environment variable |
| Suppress transcript writes in interactive, `-p`, and Agent SDK sessions | [`CLAUDE_CODE_SKIP_PROMPT_HISTORY`](/docs/en/env-vars) | Environment variable |
| Suppress transcript writes for one non-interactive run | [`--no-session-persistence`](/docs/en/cli-reference) | CLI flag with `claude -p` |

### Delete session data

Transcripts age out under the [retention sweep rules](/docs/en/claude-directory#cleaned-up-automatically). To delete a project's transcripts and related state sooner, run [`claude purge`](/docs/en/claude-directory#clear-local-data). If you delete a [background session](/docs/en/agent-view) with [`claude rm <id>`](/docs/en/agent-view#what-deleting-a-session-removes), its transcript stays on disk and remains available through `claude --resume`.

### Name the project directory yourself

By default, Claude Code derives the `<project>` name from the whole working directory path. To choose the name yourself, set `CLAUDE_CODE_PROJECT_DIR_NAME` alongside `CLAUDE_CONFIG_DIR`. Claude Code then stores that session's transcripts and [auto memory](/docs/en/memory#auto-memory) under your name. This suits a host that embeds Claude Code and gives each session its own config directory. Requires Claude Code v2.1.234 or later.

For example, this launch keeps tenant A's data under `/srv/tenant-a` and names its project directory `work`:

```bash theme={null}
CLAUDE_CONFIG_DIR=/srv/tenant-a CLAUDE_CODE_PROJECT_DIR_NAME=work claude
```

Claude Code writes the session's transcripts to `/srv/tenant-a/projects/work/` and its auto memory to `/srv/tenant-a/projects/work/memory/`, whatever the working directory is.

Three rules apply when you set it:

* **Set `CLAUDE_CONFIG_DIR` too**: the name doesn't vary with the working directory, so under the default `~/.claude` it would merge every project's transcripts and auto memory into one directory. Claude Code ignores `CLAUDE_CODE_PROJECT_DIR_NAME` when `CLAUDE_CONFIG_DIR` is unset.
* **Use 1-64 letters, digits, hyphens, or underscores**: don't use a Windows device name such as `con`. Claude Code ignores any other value and uses the derived name.
* **Set it in the shell environment that starts `claude`**: Claude Code reads it once at startup from that environment, so an `env` block in a settings file can't set it.

Set the same `CLAUDE_CODE_PROJECT_DIR_NAME` value each time you start Claude Code with that `CLAUDE_CONFIG_DIR`. If you omit it, Claude Code reads and writes the directory with the derived name again. To list the interactive sessions stored under the name you chose, press `Ctrl+A` in the [session picker](#use-the-session-picker). To resume a session stored under either name, run [`claude --resume <session-id>`](#resume-a-session).

## See also

These pages cover related session and parallelism mechanics:

* [Worktrees](/docs/en/worktrees): run isolated parallel sessions on separate branches
* [Checkpointing](/docs/en/checkpointing): rewind code and conversation to an earlier point
* [Context window](/docs/en/context-window): what fills context and what survives compaction
* [Non-interactive mode](/docs/en/headless): session behavior under `claude -p`