# Share a cloud or Remote Control session
Source: https://code.claude.com/docs/en/share-sessions

Check what recipients of a shared Claude Code session can read, choose who can open the link, and stop sharing.

You can share a [cloud session](/docs/en/claude-code-on-the-web) or a [Remote Control](/docs/en/remote-control) session with a link so that other people can read the conversation.

> [!NOTE]
>
> To share a claude.ai chat, see [Share and unshare chats](https://support.claude.com/en/articles/10593882-share-and-unshare-chats).

## What recipients see

When you share a cloud or Remote Control session, recipients see the conversation so far, with Claude's tool calls and their results, including content such as:

* **Messages**: your prompts, images you added, the names of files you attached, and Claude's replies and thinking
* **Code and commands**: file contents that Claude read, wrote, or edited, and commands that you or Claude ran, with their output
* **Credentials**: keys or tokens that appear in a message, a file, or command output
* **Other repositories**: results of Claude's GitHub searches, which can include private repositories that recipients can't open
* **Connector results**: what a [connector](/docs/en/mcp#use-mcp-servers-from-claude-ai) returned, such as emails, documents, and Slack messages
* **Web content**: pages that Claude read and screenshots it took
* **Your setup**: names of connectors Claude used, and names and descriptions of any connectors, [skills](/docs/en/skills), and [plugins](/docs/en/plugins/overview) it looked up

Your display name appears on the shared session. On a Max, Ultra, or Pro plan, you can [hide it](#share-from-a-max-or-pro-account).

Recipients also see messages added to the session after you shared, until you [stop sharing](#stop-sharing-a-session).

### What recipients see in a Remote Control session

When you share a Remote Control session, recipients can also see:

* The contents of files Claude read on your computer during the session, including files outside the folder you started the session in
* Text and screenshots of pages Claude opened during the session through the [Claude in Chrome extension](/docs/en/chrome), including sites where you're signed in

## Share a session

[Check the session](#check-a-session-before-you-share) first. Then select **Share** at the top of the session, choose **Team** or **Public**, whichever your plan offers, select **Copy link**, and send the link.

### Check a session before you share

To catch sensitive content before you share, check your session in the [**Verbose** view](/docs/en/desktop#switch-view-modes). Recipients can read tool inputs and results, including those behind [connector](/docs/en/mcp#use-mcp-servers-from-claude-ai) widgets and [artifact](/docs/en/artifacts) cards.

To check a session on claude.ai or in Claude Desktop, switch to **Verbose**, which expands tool calls, and read the session:

1. Open the **⋯** menu after the session title.
2. Select **View options** or **Transcript view**. If you don't see either, select **More** first.
3. Select **Verbose**.
4. Read the conversation, including its tool calls, and look for the content listed in [What recipients see](#what-recipients-see).
5. If Claude used [subagents](/docs/en/sub-agents), open each subagent's row in the conversation to read its work.

> [!WARNING]
>
> If you see only a card even in **Verbose**, such as the findings list from [`/code-review`](/docs/en/code-review-local), assume recipients can read the tool input and result behind it.

If the session contains something recipients shouldn't see, keep it **Private**.

The server [blocks sharing in some cases](#unshareable-sessions), but a session it lets you share can contain sensitive content.

### Share from an Enterprise or Team account

On Enterprise and Team plans, other members of your claude.ai organization may be able to open a session you share:

* **Visibility options**: **Private** and **Team**
* **Repository access**: to open a cloud session you shared, recipients need access to each of its private repositories through their [connected GitHub account](/docs/en/web-quickstart#connect-github). Members without repository access may be able to open a Remote Control session's link.

### Share from a Max, Ultra, or Pro account

On Max, Ultra, and Pro plans, anyone who has the link and is signed in to claude.ai may be able to open a session you share:

* **Visibility options**: **Private** and **Public**
* **Repository access**: the **Require repository access to view your shared sessions** toggle is off by default. Turn it on to limit the cloud sessions you share to recipients with access to each session's private repositories. People without repository access may be able to open a Remote Control session's link.

To turn on that toggle or turn off the **Show your name** toggle, go to [**Settings > Privacy**](https://claude.ai/settings/data-privacy-controls) on claude.ai and click **Manage** next to **Shared Code sessions**.

## Stop sharing a session

To stop sharing a session you shared, set its visibility back to **Private**. Do this before you move on from a session or an organization, because the link keeps working after you:

* Archive the session
* Turn off Remote Control or close your terminal
* Leave or are removed from the organization, for a link you shared as **Team**

For what ends a link without you setting it to **Private**, see [Links that stop opening](#links-that-stop-opening).

## Troubleshoot sharing

You can't share a session when your organization has turned sharing off or the server refuses that session. A link can also stop opening after you share it.

### Sharing is turned off for your organization

If **Share** is dimmed with "Sharing is disabled by your organization.", ask an [Owner](/docs/en/server-managed-settings#access-control) to turn on **Share cloud sessions** in [**Organization settings > Data and privacy**](https://claude.ai/admin-settings/data-privacy-controls). You need this setting on to share Remote Control sessions too.

Under some compliance configurations, you can't share sessions even with the setting on.

### Sessions you can't share

You can't share some sessions because they may hold content that recipients shouldn't see. If sharing fails with a message such as "This session can't be shared.", trying again doesn't help.

For example, on Enterprise and Team plans, you can't share a cloud session that uses [uploaded code](/docs/en/claude-code-on-the-web#send-local-repositories-without-github), because there's no way to check who's allowed to see that code. To share work on that code, start a new session whose repository is on github.com and wasn't uploaded.

### Links that stop opening

If recipients can't open a link, check for these causes:

* **Visibility**: the session is **Private**, or the recipient isn't signed in to claude.ai or is outside your organization on a **Team** link. Check [who can open the link](#share-a-session).
* **Repository access**: the link [requires repository access](#share-a-session), and the recipient's GitHub account can't read the repository. Ask them to [connect an account](/docs/en/web-quickstart#connect-github) that can.
* **Uploaded or non-GitHub code**: the link requires repository access, and the code was [uploaded](/docs/en/claude-code-on-the-web#send-local-repositories-without-github) or is on a Git host such as GitLab or Bitbucket. Share from a session whose repository is on github.com and wasn't uploaded.
* **Invalid link**: the share link may not match the address in your browser, and a **Public** link changes when you stop sharing and share again. Copy the current link from **Share** and send it.
* **Organization setting**: [**Share cloud sessions** is off](#sharing-is-turned-off-for-your-organization) for the organization. Ask an Owner to turn it back on.
* **Upgraded plan**: you shared a **Public** link, then upgraded your plan to Team or Enterprise. The link follows the rules for [Enterprise and Team accounts](#share-from-an-enterprise-or-team-account).
* **Downgraded plan**: you shared a **Public** link, then moved to the Free plan. [Upgrade](https://claude.ai/upgrade) to a Max, Ultra, or Pro plan, and the same link opens with no further step.

You can't restore the link in these cases:

* The session was deleted
* The session became [one you can't share](#unshareable-sessions)
* You shared a **Public** link, then [moved your personal account](https://support.claude.com/en/articles/9267400-move-your-personal-claude-account-to-a-team-or-enterprise-organization) into an existing organization
* Anthropic turned off the link, for example after an abuse or copyright review. The session shows as **Private**, and sharing it again fails with "Couldn't share this session. Try again."

## Related resources

* [Use Claude Code in the cloud](/docs/en/claude-code-on-the-web): archive, delete, and move cloud sessions
* [Remote Control](/docs/en/remote-control): continue a local session from another device