# Get a pull request ready with /ship and /steward
Source: https://code.claude.com/docs/en/ship-command

Run `/ship` to open a pull request, get a review, and have Claude work on feedback and failing checks, or `/steward` to skip the review on an open one.

`/ship` is a Claude Code command that opens a pull request for your change if your branch doesn't have one. Claude reviews your change and works on feedback and failing checks to help get it ready to merge.

`/ship` works on GitHub, GitLab, Bitbucket, and Azure DevOps. GitLab calls a pull request a merge request. To start, [set up `/ship`](#set-up-%2Fship-and-%2Fsteward), on a public host or [your company's own server](#connect-a-self-hosted-server).

After you type `/ship`, your change goes through these steps:

![Diagram of what happens after you type /ship. In your session, Claude Code opens a pull request and reviews it with /code-review. Then the watch starts: Claude pushes fixes to your branch and responds to checks, comments, and conflicts. When the pull request is ready, you merge it.](https://mintcdn.com/claude-code/YB7cfQ3GGHWloF2k/images/ship-flow.svg?fit=max\&auto=format\&n=YB7cfQ3GGHWloF2k\&q=85\&s=821ce37cf6a0fe5206f2e6714c6a866c)

1. **Pull request**: `/ship` can [commit your work, push your branch, and open the pull request](#what-%2Fship-commits-and-pushes) as you
2. **Review**: Claude reviews your change with [`/code-review`](/docs/en/code-review-local)
3. **Watch**: Claude keeps checking the pull request from your Claude Code session. It works on failing checks, merge conflicts, reviewers' comments, and the findings from its review, and pushes fixes. This ongoing work is called a watch
4. **Merge**: once the pull request is ready, merge it yourself

## When to use /ship and /steward

Use `/ship` when your change is finished, and [`/steward`](#start-a-watch-with-%2Fsteward) to skip the review on an open pull request. Both run in your session, so their work counts toward your plan's usage or API billing.

Claude Code has other features for reviews and fixes:

| You want | Use |
| :- | :- |
| A review alone | [`/code-review`](/docs/en/code-review-local) |
| Fixes as feedback arrives, from a cloud session | [Auto-fix](/docs/en/claude-code-on-the-web#auto-fix-pull-requests) or `/autofix-pr` |
| Agents for whole repositories, billed to an organization | [Claude Ship](/docs/en/claude-ship) |

## Set up /ship and /steward

You run both commands in your local clone. Check these requirements first:

* **Claude Code**: use v2.1.333 or later for GitHub, and v2.1.348 or later for the other hosts. If `/ship` is missing, see [/ship isn't available in your session](/docs/en/ship-command-troubleshooting#%2Fship-isn’t-available-in-your-session)
* **git**: 2.38 or later. On native Windows, a [watch](#what-claude-does-during-a-watch) needs [Git for Windows](/docs/en/setup#install-on-native-windows) and Claude Code v2.1.339 or later
* **Permission mode**: choose [auto mode](/docs/en/permission-modes#eliminate-prompts-with-auto-mode) if you want Claude to work unattended. In [Manual mode and `acceptEdits` mode](/docs/en/permission-modes#available-modes), Claude waits at each prompt. No watch starts in plan mode, in `bypassPermissions` mode, or in a [background session](/docs/en/agent-view)

> [!WARNING]
>
> Run a watch only where you trust everyone who can merge to the base branch or push to your branch. Any of them can run programs on your computer with your credentials.

### Get your change ready

`/ship` can commit all your uncommitted changes, new files included, and push your unpushed commits. Before you type it, take these steps:

1. In your shell, run `git status`, then `git stash push -u -- <file>` for each file that you don't want in the pull request. After the watch ends, `git stash pop` brings each one back. Move commits that aren't ready to another branch.
2. Look inside your files for secrets, because `/ship` checks only file names, such as `.env`. A deny rule such as `Read(./notes.txt)` doesn't keep a file out of the commit.
3. In a public repository, commit your change yourself on a branch other than the default branch, because `/ship` doesn't commit there.
4. In a GitLab, Bitbucket, or Azure DevOps clone with more than one remote, [push a new branch yourself](#open-a-pull-request-yourself).

### Sign in to your code host

To let `/ship` open pull requests, sign in to your host once:

> [tab] GitHub
>
> Install the [GitHub CLI](https://cli.github.com) 2.63 or later and run `gh auth login` in your shell. For GitHub Enterprise, add `--hostname <host>`.

> [tab] gitlab.com, bitbucket.org, or Azure DevOps
>
> With a Claude API key, a cloud provider such as Amazon Bedrock, a Claude apps gateway, or a HIPAA-ready organization, `/ship` [doesn't push for you](/docs/en/ship-command-troubleshooting#your-session-has-a-limited-watch).
>
> Otherwise, both HTTPS and SSH remotes need a saved sign-in, usually a token:
>
> 1. Type `/ship`. If git already has a sign-in that your host accepts, `/ship` can [commit, push, and open the pull request](#run-%2Fship-on-a-finished-change) now. If you already use the [GitLab CLI](https://gitlab.com/gitlab-org/cli) (`glab`), `/ship` can use that sign-in to open the pull request.
> 2. If `/ship` prints steps to create and save a token, follow them in another terminal. On GitLab, create a personal access token with the `api` scope. Let Claude's review finish, then type the same command again.
>
> If you see a sign-in dialog instead, follow its steps.
>
> On bitbucket.org and Azure DevOps, Claude can skip teammates' comments. In a private repository, you can [allow them](#add-a-reviewer-or-a-review-bot).

### Connect a self-hosted server

You can connect your company's own GitLab or Bitbucket Data Center server. That doesn't work with [a Claude API key, a cloud provider, a Claude apps gateway, or a HIPAA-ready organization](/docs/en/ship-command-troubleshooting#your-session-has-a-limited-watch). For GitHub Enterprise, [sign in with `gh`](#sign-in-to-your-code-host).

> [!WARNING]
>
> Connect only a server that you trust. `/ship` and `/steward` send [your saved password or token](#where-your-gitlab-bitbucket-or-azure-devops-token-goes) to its web API.
>
> To stop that, change `yes` to `no` under `codeHostReads` in `~/.claude.json`.

To connect your server, follow these steps in the Claude Code CLI:

1. [Get your change ready](#get-your-change-ready), because `/ship` continues to the commit and push.
2. Type `/ship` with the address of the repository's page, as in `/ship https://git.example.com/team/app`.
3. When Claude Code asks about your server, now or after the next step, select **Yes**. The preselected answer skips `/ship`'s own commit and push.
4. If a dialog asks for a token, create one and paste it there. If `/ship` prints steps to create and save a token, follow them in another terminal, then retype the same `/ship` command after Claude's review finishes.

On Azure DevOps Server, Gitea, or GitLab under a subpath, [open the pull request yourself](#open-a-pull-request-yourself). A watch there can resolve conflicts and push, but can't see checks or comments.

### What differs by code host

This table shows where hosts differ:

| Topic | GitHub | GitLab, Bitbucket, and Azure DevOps |
| :- | :- | :- |
| Who gets the commit, push, and replies | Everyone who has `/ship` | Not available with a Claude API key or in a [HIPAA-ready organization](/docs/en/hipaa-setup). Not yet available through a [Claude apps gateway](/docs/en/claude-apps-gateway) or a [cloud provider](/docs/en/third-party-integrations) such as Amazon Bedrock. Those sessions can get a review and a [limited watch](/docs/en/ship-command-troubleshooting#your-session-has-a-limited-watch) |
| Whose comments Claude works on, besides yours | People with write access, and Claude's bot on github.com | GitLab: people with the Developer role or higher. Bitbucket: default reviewers, and on Data Center, people who can push. Azure DevOps: people that a branch policy names individually as required reviewers |
| Failed checks | Claude reads GitHub Actions logs and re-runs failed jobs | Claude reads logs only from GitLab CI/CD, Bitbucket Pipelines, and Azure Pipelines. It can re-run some GitLab jobs and Azure builds |
| A pull request from a fork | Add [a remote for the parent repository](/docs/en/ship-command-troubleshooting#github-enterprise-and-forks). If you can't push there, a watch runs only until another person comments or reviews | Claude can't see its checks or comments. Name the base, as in `/ship upstream/main` |
| Another base branch | Open the pull request yourself | Name it each time, as in `/ship origin/develop` |
| An ask rule on `git push`, or a managed hook on shell commands | In a terminal, `/ship` still commits and pushes | In a terminal, `/ship` leaves the commit and push to you |
| With the [sandbox](/docs/en/sandboxing) on | In a terminal, use an HTTPS remote | In a terminal, use auto mode and an HTTPS remote. An admin's [locked domain list](/docs/en/settings-reference#sandbox-network-allowmanageddomainsonly) can stop the push |

## Run /ship or /steward

In a terminal, open Claude Code in your clone, then type `/ship` or `/steward` at the prompt.

### Run /ship on a finished change

If you made the change with Claude, use that same session, because Claude writes the commit message from the session's conversation. Anyone who can see the pull request can read that message.

> [!NOTE]
>
> After you press Enter, `/ship` can [commit your work, push your branch, and open the pull request](#what-%2Fship-commits-and-pushes) as you. Before the commit, and again before the push, a line that ends `(esc to cancel)` says what's about to happen. To cancel, press `Esc` within a few seconds, before `/ship` continues automatically.

If you cancel before the push, a commit that `/ship` made stays. To undo it and keep your files, run `git reset HEAD~1` in your shell.

### What /ship commits and pushes

Before the review, `/ship` can commit your changes, push the branch, and open the pull request. On the default branch, it makes a new branch and switches your checkout to that branch.

`/ship` does something else in these cases:

* **Someone else's pull request is open for the branch**: `/ship` itself doesn't commit or push your work
* **An uncommitted file's name suggests a secret, such as `.env`**: in a repository that isn't public, `/ship` doesn't commit or push anything itself
* **Your own pull request is already open for the branch**: `/ship` can commit and push onto it. [In some cases](/docs/en/ship-command-troubleshooting#your-pull-request-is-already-open), it doesn't commit your changes. On bitbucket.org, turn off auto-merge first, because that push could merge before the review
* **The repository is public**: `/ship` doesn't commit your changes. In a terminal, it pushes the commits on a branch other than the default branch and opens a pull request, if none is open

If a watch follows, your unpushed commits [can go up with Claude's next push](#keep-working-while-a-watch-runs). For other cases, see [/ship committed or pushed nothing](/docs/en/ship-command-troubleshooting#%2Fship-committed-or-pushed-nothing).

### Open a pull request yourself

For a draft, a fork, or your repository's pull request template, or where `/ship` doesn't push for you, follow these steps:

1. Commit your work on a branch other than the default branch, and run `git push -u origin <branch>` in your shell.
2. Open the pull request on your host.
3. Type `/ship` at the Claude Code prompt, or `/steward` if Claude has already reviewed the change.

### Start a watch with /steward

To skip the review and start a watch, check out the branch of your own open pull request and type `/steward` at the Claude Code prompt. Before you leave a watch alone, see [Decide where to run a watch](#decide-where-to-run-a-watch).

`/steward` is separate from [PR Steward](/docs/en/pr-steward), the agent that an organization sets up. If your pull request has a PR Steward label, [take over from PR Steward](/docs/en/ship-command-troubleshooting#your-pull-request-or-branch-isn’t-ready-for-a-watch) before you start a watch.

### Run /ship in VS Code or the Desktop app

In the [VS Code extension](/docs/en/vs-code) and the Desktop app's [Code tab](/docs/en/desktop), `/ship` can show a card that waits for your answer before the commit and the push:

* **Allow**: `/ship` [commits, pushes, and opens the pull request](#what-%2Fship-commits-and-pushes), then Claude reviews your change
* **Deny**: `/ship` ends with no review. A watch that's already running continues
* **Allow, and don't ask again**: VS Code can show this option. `/ship` continues as with **Allow**, and saves a `Ship` allow rule for the repository in your [user settings](/docs/en/settings#settings-files-and-who-they-affect). Requires Claude Code v2.1.347 or later

To be asked again, remove the `Ship` rule in [`/permissions`](/docs/en/permissions#manage-permissions).

In VS Code and the Desktop app, `/ship` skips the card and its own commit and push [in some cases](/docs/en/ship-command-troubleshooting#%2Fship-committed-or-pushed-nothing), such as a public repository or sandboxing turned on.

## What Claude does during a watch

A watch is Claude's ongoing work on your pull request, which starts after `/ship`'s review or when you type `/steward`. Claude uses your sign-ins, so its work appears under your name.

In auto mode, Claude can take these actions without asking:

* Work on the review findings that it judges to be problems
* Post one comment that sums up its review
* Push commits to your branch
* Merge the base branch into yours, for example to resolve conflicts
* Work on failing checks, and [on most hosts](#what-differs-by-code-host) re-run failed ones
* Answer review comments, resolve threads, and on GitHub re-request reviews

When checks pass and comments are answered, Claude can say so in the session. Merge the pull request yourself. What can merge depends on your permissions and your repository's branch rules.

### Add a reviewer or a review bot

Claude works on comments from you and [from some reviewers by default](#what-differs-by-code-host). You can add others that you [trust](#whose-comments-to-trust):

* **A review bot**: type `/steward +` and the bot's [name](/docs/en/ship-command-troubleshooting#claude-skips-a-review-bot’s-comments), as in `/steward +my-lint-bot`
* **A reviewer in a private bitbucket.org or Azure DevOps repository**: Claude can skip their comments until you allow them. Add them as a reviewer. After they comment, type `/steward` and answer yes to `Let Claude act on this reviewer's comments`. You can change your answer under `codeHostReviewers` in `~/.claude.json`

### Keep working while a watch runs

While a watch runs, keep the session open, the computer awake, and your pull request's branch checked out. Claude edits files in the same checkout as you.

* **To start your next change**: work in another folder, such as a second clone of the repository, and open another Claude Code session there
* **To push your own commits**: name the remote and branch, as in `git push origin <branch>`. If you change git's settings, for example with `git push -u` or `git branch -u`, the watch ends
* **Commits that you haven't pushed**: they can go up with Claude's next push
* **Your uncommitted work**: Claude can edit a file that you're working on, and can commit it. When Claude acts without a message from you, Claude Code refuses these commands from Claude: `git stash`, `git reset`, `git checkout`, `git add -A`, and `git commit -a`

### Ask Claude to check with you first

To see `/ship`'s review findings or a reviewer's comment before Claude acts on them, send a message like this one while the review is running:

```text theme={null}
From now on, don't push code changes or reply to reviewers without asking me first. Show me the review findings and wait.
```

That message is a request to Claude, and Claude Code doesn't enforce it.

### Save instructions for watches in a repository

To tell Claude which checks matter and how to run the tests, save instructions at `.claude/skills/steward/SKILL.md` in the repository's top folder. [PR Steward reads the same file](/docs/en/pr-steward-pull-requests#save-pr-steward-instructions-for-everyone-in-a-repository), and that section has an example.

Claude can skip a line that installs or downloads something, and [what Claude Code blocks during a watch](#what-claude-code-blocks-during-a-watch) stays the same. If you add or edit the file yourself while a watch runs, the watch ends.

## Check, stop, or restart a watch

A [watch](#what-claude-does-during-a-watch) runs in your session, so you check it and stop it at the Claude Code prompt.

### Check whether a watch is running

In a terminal, type `/tasks` at the Claude Code prompt. Once the review is done and while Claude is idle, a running watch appears in the list as a scheduled task whose name starts with `/steward --tend`.

### What ends a watch

After a watch ends, look for a line that starts `Stopped watching`. [A watch stopped](/docs/en/ship-command-troubleshooting#a-watch-stopped) lists reasons that it gives.

The watch ends in cases such as these:

| Where | What ends the watch |
| :- | :- |
| On the pull request | It's merged or closed, [PR Steward](/docs/en/pr-steward) labels it, or seven days pass. A watch that can't see checks or comments can continue after you close it |
| At the keyboard | In a terminal, you press `Esc` or `Ctrl+C` at the prompt or while Claude is working. One press can end the watch, with no confirmation. Stopping Claude in the Desktop app can end it too |
| In your checkout | You check out another branch, or change git's settings |
| In the session | The session ends, you start another watch or a `/loop` with a task, you run `/clear`, `/resume`, or `/branch`, or the session is in plan mode when Claude next checks the pull request |
| After a failure | An error, a declined prompt, or a usage limit can end it early |

### Stop or restart a watch

To end a watch, type `/ship stop` at the Claude Code prompt in the session that runs it. If Claude is working when you type it, the watch ends when the current turn does, so what Claude pushes or posts in that turn still reaches the pull request. To stop the turn as well, press `Esc`.

To start a watch again, type [`/steward`](#start-a-watch-with-%2Fsteward), with any base branch or bot that you named.

## Decide where to run a watch

During a [watch](#what-claude-does-during-a-watch), Claude works with your sign-ins.

### What Claude Code blocks during a watch

When Claude acts without a message from you, Claude Code blocks Claude's direct `gh` and `git` commands that merge the pull request, approve it, turn on auto-merge, or force-push.

At those times, Claude Code also limits Claude's `gh` and `git` commands to a short list, and refuses tools that the watch doesn't need, such as connectors, `WebFetch`, and `WebSearch`. To see these limits, type `/ship terms` while the watch runs.

> [!WARNING]
>
> The watch uses your code host sign-ins, so it could still merge a pull request that your repository's branch rules let you merge without another person's approval. See [When a watch can lead to a merge](#when-a-watch-can-lead-to-a-merge). A setting in your session, such as a permission rule or a hook, can [let commands past the limits](/docs/en/ship-command-troubleshooting#messages-during-a-watch).

### Code that a watch runs on your computer

Code from each of these sources can run on your computer during a watch, with your credentials:

| Source | What happens |
| :- | :- |
| The base branch | Claude can merge the base branch into yours, including scripts that run by themselves |
| Other people's pushes to your branch | Claude is instructed to merge them in |
| Programs from your branch, such as your tests | Claude runs them. They can merge or force-push with your credentials. Claude Code checks only the command that starts them, under the session's permission mode |
| Your Claude Code hooks | They run without asking, and may run a file that Claude has edited |
| [`.claude/skills/steward/SKILL.md`](/docs/en/pr-steward-pull-requests#save-pr-steward-instructions-for-everyone-in-a-repository) | Claude follows it if your checkout has one. Anyone who can merge to the repository can write that file |

If Claude Code sees that a merge of the base branch or of other people's pushes would change its settings, `.mcp.json`, or git's config files, Claude leaves that merge to you.

### Whose comments to trust

Comments can lead Claude to run commands and push, so only add reviewers and bots you trust. Filtering by author isn't a security boundary. On Bitbucket and Azure DevOps, Claude can act on comments from default and required reviewers even without push access.

### When a watch can lead to a merge

Cases such as these can lead to a merge:

| Case | What happens |
| :- | :- |
| Auto-merge, or auto-complete, is on for the pull request | The host merges once the checks and reviews allow. What Claude does during the watch, such as resolving a thread, can bring that about. To prevent that, turn off auto-merge or auto-complete |
| In a terminal session, you type a message while Claude is idle | [Claude Code's limits](#what-claude-code-blocks-during-a-watch) are off while Claude answers your message. They're also off while Claude handles a background task's result that arrives during that time. In auto mode, Claude may then be allowed to merge |

### Permission rules and hooks that apply to /ship and /steward

Claude Code runs `/ship`'s own commit, push, and pull request commands itself, [outside the sandbox](/docs/en/sandbox-reference#what-runs-outside-the-sandbox). During a watch, when Claude acts without a message from you, it writes its git fetches, merges, commits, and pushes in the form `git -c core.hooksPath=/dev/null push`. On native Windows, the form is `git -c core.hooksPath=//./NUL push`.

This table shows how rules and hooks apply:

| Setting | For `/ship`'s own commit and push | During a watch |
| :- | :- | :- |
| A [deny rule](/docs/en/permissions#manage-permissions) such as `Bash(git push *)` | `/ship` leaves those steps to you | No watch starts |
| A rule that asks on `Bash(git push *)` or `Bash(git *)` | `/ship` [can still commit and push](#what-differs-by-code-host) without that prompt | The rule applies, including in auto mode. When the rule prompts you, the watch waits for your answer |
| Auto mode's check, and tool hooks such as `PreToolUse` | They don't run. In VS Code and the Desktop app, `/ship` can skip the commit and push if your organization or the repository has a `PreToolUse` or `PermissionRequest` hook on shell commands | They don't apply to the `gh`, `glab`, and `git` commands that Claude Code runs itself, outside the sandbox, for example to read the pull request |
| Git hooks in the repository's hooks folder | They run | They don't run for Claude's fetches, merges, commits, and pushes on those turns |

### Where your GitLab, Bitbucket, or Azure DevOps token goes

On GitLab, Bitbucket, and Azure DevOps, Claude Code reads and writes through the host's web API. It can send that API the token or password that git keeps for the repository's HTTPS address, or your `glab` token. An SSH remote doesn't prevent that, except in a [limited watch](/docs/en/ship-command-troubleshooting#your-session-has-a-limited-watch).

Claude Code handles that sign-in this way:

* **Where it's sent**: gitlab.com, api.bitbucket.org, dev.azure.com, or your self-hosted server. You're asked first only for a self-hosted server
* **Where git's sign-in is kept**: in your git [credential helper](https://git-scm.com/docs/gitcredentials). The `store` helper keeps it unencrypted on disk
* **Where a pasted token is kept**: a token that you paste into a sign-in dialog is kept in the macOS Keychain or [with your Claude login](/docs/en/authentication#credential-management)
* **To stop the web API calls**: add the host's name, with no port, to [`sandbox.network.deniedDomains`](/docs/en/settings-reference#sandbox-network-denieddomains). That also stops `/ship`'s commit and push. A notice that Claude Code is `about to read` the API can still appear, but the call isn't made. Git commands that Claude Code runs itself still contact the host

## Turn off /ship and /steward for your organization

To turn off both commands, set these keys under [`skillOverrides`](/docs/en/skills#override-skill-visibility-from-settings) in [managed settings](/docs/en/managed-settings). `ship-local` is the skill behind `/ship`.

This example turns off both:

```json theme={null}
{
  "skillOverrides": {
    "ship-local": "off",
    "steward": "off"
  }
}
```

You can also set [`CLAUDE_CODE_DISABLE_SHIP`](/docs/en/env-vars#variables) to `1`, for example under `env` in managed settings.

To stop `/ship`'s own pushes, put a [deny rule](/docs/en/permissions#manage-permissions) such as `Bash(git push *)` in managed settings. With that rule, no watch starts.

## Arguments for /ship and /steward

To combine arguments, put the effort level first, as in `/ship low +my-lint-bot`.

| You type | Commands | What it does |
| :- | :- | :- |
| `low`, `medium`, `high`, `xhigh`, or `max` | `/ship` | Asks for a review at that effort level. The default is `high` |
| `41`, or a pull request's URL | `/ship`, `/steward` | On GitHub, works on that pull request. For a watch, it has to be your own, with its branch checked out |
| `+botname` | `/ship`, `/steward` | Also reads [that bot's comments](#add-a-reviewer-or-a-review-bot) |
| `origin/develop`, or another remote and branch | `/ship`, `/steward` | On GitLab, Bitbucket, and Azure DevOps, names the base branch. Type it from a branch other than the default branch |
| Your repository's web address | `/ship`, `/steward` | [Connects a self-hosted GitLab or Bitbucket server](#connect-a-self-hosted-server) |
| `stop` | `/ship`, `/steward` | Ends the watch |
| `terms` | `/ship`, `/steward` | Shows what Claude may do during a watch and what limits it. Type it while the watch runs to see your host's terms |

## Related resources

* [Troubleshoot `/ship` and `/steward`](/docs/en/ship-command-troubleshooting): messages that the commands print, and what to do