# Troubleshoot /ship and /steward
Source: https://code.claude.com/docs/en/ship-command-troubleshooting

Look up a message or a symptom from `/ship` or `/steward`: a missing command, nothing committed or pushed, a watch that didn't start, or one that stopped.

[`/ship`](/docs/en/ship-command) is a Claude Code command that opens a pull request or merge request on GitHub, GitLab, Bitbucket, or Azure DevOps. Claude reviews your change, then keeps working on the pull request from your session. This ongoing work is called a watch. `/steward` starts a watch on a pull request that's already open.

To find a message that Claude Code printed, search this page for its words.

The following table lists problems with `/ship` and `/steward` and the section that covers each:

| What happened | Go to |
| :- | :- |
| `/ship` isn't in the `/` menu, or Claude Code doesn't recognize it | [/ship isn't available in your session](#%2Fship-isn’t-available-in-your-session) |
| You typed the command and it printed a message without starting | [/ship or /steward printed a message and didn't start](#%2Fship-or-%2Fsteward-printed-a-message-and-didn’t-start) |
| It ran, and nothing was committed or pushed | [/ship committed or pushed nothing](#%2Fship-committed-or-pushed-nothing) |
| On your company's own GitLab or Bitbucket server, `/ship` opened nothing, or Claude can't see checks or comments | [Claude Code can't use a self-hosted server's web API](#claude-code-can’t-use-a-self-hosted-server’s-web-api) |
| Your repository is on GitLab, Bitbucket, or Azure DevOps | [/ship on GitLab, Bitbucket, or Azure DevOps](#%2Fship-on-gitlab-bitbucket-or-azure-devops) |
| The pull request is open, and Claude isn't following up on it | [No watch started](#no-watch-started) |
| Claude was following up, and stopped | [A watch stopped](#a-watch-stopped) |
| A message appeared while Claude was following up | [Messages during a watch](#messages-during-a-watch) |
| The pull request isn't what you expected | [Pull request results that you didn't expect](#pull-request-results-that-you-didn’t-expect) |
| A custom `/ship` or `/steward` command stopped working | [A custom /ship or /steward command stopped loading](#a-custom-%2Fship-or-%2Fsteward-command-stopped-loading) |

## /ship or /steward is missing or doesn't start

Start here when the command is missing, or when it prints a message.

### /ship isn't available in your session

`/ship` is missing from the `/` menu, typing it starts `/code-review`, or you see `Unknown command: /ship`. If you're in a cloud session, run `/ship` from the Claude Code CLI in your local clone instead.

On your own machine, take these steps:

1. Run `claude update` in your shell, then quit and start `claude` again. In VS Code or the Desktop app, update the extension or [the app](/docs/en/desktop#claude-code-version-in-the-code-tab) instead, then start a new session.
2. If `/ship` is still missing, quit and start `claude` once more, because a new feature [can take a second start](/docs/en/env-vars#first-session-after-an-install-or-upgrade) to show.
3. Outside the Desktop app, run `/status` at the Claude Code prompt. Its `Setting sources` line lists the settings that loaded. In each of your own [settings files](/docs/en/settings#find-or-create-your-settings-files), remove [`disableBundledSkills`](/docs/en/settings-reference#disablebundledskills) and any `ship-local` entry under [`skillOverrides`](/docs/en/skills#override-skill-visibility-from-settings). To change managed settings, ask your administrator.
4. Check whether your session [skips feature-flag fetching](/docs/en/env-vars#features-that-need-feature-flag-fetching). On a third-party provider or in a Claude apps gateway session, `/ship` requires Claude Code v2.1.331 or later. In any other session, unset any variable that turns fetching off, such as `DISABLE_TELEMETRY`. In the Desktop app with a third-party provider, `/ship` and `/steward` can be off, so run them from the CLI.
5. Check whether [`CLAUDE_CODE_DISABLE_SHIP`](/docs/en/env-vars#variables) is set, in your shell or under `env` in a settings file. Unset it, then quit and start `claude` again. The variable requires Claude Code v2.1.331 or later.
6. In a terminal session, run [`/plugin`](/docs/en/plugins/install#manage-installed-plugins) and turn on **Ship** in the **Built-in** tab if it's off.

### A skillOverrides entry turns off /ship or /steward

If you see `Skill "ship-local" is disabled via skillOverrides`, or the same message for `steward`, remove the command's [`skillOverrides`](/docs/en/skills#override-skill-visibility-from-settings) entry from your settings. To change an entry in managed settings, ask your administrator.

### /ship or /steward printed a message and didn't start

This table lists messages that `/ship` or `/steward` prints without starting, by their opening words, and what to do:

| Message | What to do |
| :- | :- |
| `This session was started by another session` | Run it in a session that you started yourself |
| `Usage: /ship` or `Usage: /steward` | Check what you typed against [the arguments](/docs/en/ship-command#arguments-for-%2Fship-and-%2Fsteward) |
| `Nothing started. /ship starts only from a line that you type`, the same for `/steward`, or `Nothing started. This line` | Type the command yourself at the Claude Code prompt |
| `Nothing started. Claude Code's built-in /ship is turned off while`, or the same for `/steward` | Unset the variable that the message names, such as `CLAUDE_CODE_DISABLE_SHIP`, then start Claude Code again |
| `/ship comes from the built-in plugin Ship` or `Nothing started. Claude Code's built-in /ship comes from the Ship plugin`, or the same for `/steward` | If the message names a setting such as `disableBundledSkills`, [remove the setting](#%2Fship-isn’t-available-in-your-session) first. In a terminal session on Claude Code v2.1.359 or later, run `/plugin` at the Claude Code prompt and turn on the **Ship** plugin on the **Built-in** tab. If your organization turned the plugin off, ask your administrator |
| `Nothing started. Claude Code's built-in /ship doesn't start in this kind of session`, or the same for `/steward` | You typed it somewhere such as `claude -p`. Run `claude` in a terminal and type the command there |
| `Nothing started. /ship is a command built into Claude Code`, or the same for `/steward` | You have another command with the same name, such as one from a plugin. To run that command, type its full name from the message or the `/` menu, such as `/my-plugin:ship`. To run the built-in command, type `/ship` or `/steward` again |
| `Bundled skills are disabled by your organization's policy` | Ask an Owner to turn on [**Plugins and skills**](https://claude.ai/admin-settings/skills?tab=policy) |
| `/ship didn't start:` or `/steward didn't start:` | The rest of the message says what to check. In plan mode, for example, [leave plan mode](/docs/en/permission-modes#switch-permission-modes), then run the command again |
| `/ship is turned off right now`, or the same for `/steward` | One cause is that `CLAUDE_CODE_DISABLE_SHIP` was set after the session started, for example under `env` in a settings file. Unset it, quit and start `claude` again, then run the command |
| `/ship can't start from a queued message` or `/steward can't start from a queued message` | Wait until Claude has finished, then run it again |

### The GitHub CLI isn't ready

`/ship` and `/steward` reach GitHub through the GitHub CLI, `gh`:

| Message | What to do |
| :- | :- |
| `GitHub CLI (gh) isn't installed` or `GitHub CLI (gh) isn't signed in` | Install it, run `gh auth login` in your shell, then run the command again |
| `Claude Code can't find GitHub CLI (gh)`, on [native Windows](/docs/en/setup#install-on-native-windows) | Install the GitHub CLI if you haven't. Quit Claude Code and the terminal, editor, or app that it runs in. Run `gh auth login` in a new terminal, then start Claude Code and run the command again |
| `gh couldn't tell me about a pull request here` | The words in parentheses say what failed. To see `gh`'s own error, run `gh pr view` in your shell. One cause is that none of your checkout's remotes is on a GitHub host that `gh` is signed in to. For GitHub Enterprise, run `gh auth login --hostname HOST` in your shell |
| `I can't watch the branch with git alone` or `I can't watch this branch:` | None of your checkout's remotes is on a GitHub host that `gh` is signed in to. For GitHub Enterprise, run `gh auth login --hostname HOST` in your shell, then run the command again. On another host, the message or the lines above it say what to fix, such as pushing the branch first. See [Open a pull request yourself](/docs/en/ship-command#open-a-pull-request-yourself) or [a self-hosted server's web API](#claude-code-can’t-use-a-self-hosted-server’s-web-api) |

## /ship committed or pushed nothing

In some cases, `/ship` leaves the commit or the push to you and says why. Its message can start with `Nothing committed or pushed`, `Nothing pushed`, `I didn't push anything`, `There is no pull request to watch`, or `This branch has no open pull request`. See also [/ship on GitLab, Bitbucket, or Azure DevOps](#%2Fship-on-gitlab-bitbucket-or-azure-devops).

In VS Code and the Desktop app, the message can say `didn't commit or push anything`. Causes there also include [sandboxing](/docs/en/sandboxing) turned on and [some hooks](/docs/en/ship-command#permission-rules-and-hooks-that-apply-to-%2Fship-and-%2Fsteward). In those cases, commit on a branch other than the default branch and open the pull request yourself. Otherwise, find your case and take the step in its row. Either way, run `/ship` again with the same arguments.

### Public repositories and files that /ship doesn't commit

`/ship` looks at the repository and at each changed file's name before it commits:

| Case | What to do |
| :- | :- |
| `For a public repository /ship doesn't commit anything for you` or `from this window /ship doesn't push to a public one` | Commit your work yourself, on a branch other than the default branch. If you're in VS Code or the Desktop app, switch to a terminal session |
| `By its name, this file may hold secrets` or `By their names, these files may hold secrets`, for a changed file such as `.env` or `password.txt` | If it holds no secret, commit your work yourself, on a branch other than the default branch. Otherwise, set it aside, for example with `git stash push -u -- <file>` in your shell |
| The message names empty files that you didn't create, such as `.bashrc` or `.gitconfig` | On Linux and WSL2, the [sandbox](/docs/en/sandboxing) keeps empty files in your checkout while a sandboxed command runs. The sandbox needs them until the command ends, so don't stash, commit, or delete them before then. Stop the command, for example from [`/tasks`](/docs/en/commands#all-commands), or wait for it to end, and the sandbox removes them. If they stay after every sandboxed command has ended, [remove the leftover files](/docs/en/errors#stale-sandbox-mask-files-left-by-a-killed-session) |
| `Your work changes files that can run code or set rules elsewhere`, for a file that configures git, CI, or a coding agent, such as `.gitignore` | Commit your work yourself, on a branch other than the default branch |

### Branches that /ship can't commit to or push

`/ship` needs a branch that it can commit to and push:

| Case | What to do |
| :- | :- |
| `there is nothing here to open one for`: you have no uncommitted changes, and every commit on the branch is already on the default branch, or merging them would change nothing there | Make a change, or check out the branch that holds your work |
| `you're on the default branch, which /ship never pushes` | Move your commits to a new branch, for example with `git switch -c <branch>` in your shell |
| You're in detached HEAD state, or in the middle of a rebase | Check out a branch, or finish the rebase |
| `A merge, rebase or similar is unfinished here` | Finish or abort the git operation. Aborting can discard work |

### Deny rules that forbid a commit or push

A [deny rule](/docs/en/permissions#manage-permissions), such as `Bash(git push *)`, can forbid the commit, the push, or opening the pull request. If whoever set the rule agrees, take those steps yourself.

A watch needs `git commit` and `git push` as well. If the rule forbids one of them, [have it removed](#a-tool-rule-or-hook-blocks-a-watch) before you run `/ship` again.

### Your pull request is already open

Messages such as these mean that `/ship` left newer work off your open pull request:

| Message | What it means | What to do |
| :- | :- | :- |
| `/ship didn't commit your uncommitted work` | Causes include a public repository, auto-merge turned on, and a merge or cherry-pick in progress. If [no watch can start](#no-watch-started), the review covers your uncommitted work. Otherwise, a review doesn't cover it, and your unpushed commits [can go up with Claude's next push](/docs/en/ship-command#keep-working-while-a-watch-runs) | If the message gives a `git push` line, commit the work yourself, then run that line. Otherwise, run `/ship` again when the message says to |
| `Nothing pushed` or `Nothing committed or pushed`, with a sentence about your unpushed commits, in a terminal | `/ship` didn't push those commits, for example because a file in them has a name such as `password.txt`. No watch starts, and a running watch on that pull request in this session ends | If the commits should go up, run the `git push` line in the message. If not, take the file out of every unpushed commit. Then run `/ship` again |

### GitHub Enterprise and forks

The following table shows what to do when `/ship` doesn't open the pull request:

| Message | What to do |
| :- | :- |
| `doesn't show a sign-in there` | For GitHub Enterprise, run `gh auth login --hostname HOST` in your shell |
| `can't tell that the remote` | Push the branch and open the pull request yourself |

From a fork, push the branch and open the pull request yourself, then run `/ship`. To start a watch, make sure your checkout also has a remote for the repository that the pull request goes to.

## /ship on GitLab, Bitbucket, or Azure DevOps

On [GitLab, Bitbucket, or Azure DevOps](/docs/en/ship-command#set-up-%2Fship-and-%2Fsteward), if you see a message about signing in, follow any steps that it lists. The message can start `Sign in to GitLab so` or `git gave Claude Code no sign-in for`.

If a message mentions `gh` or GitHub, run `git remote -v` in your shell. If the output lists a remote on github.com, `/ship` and `/steward` treat the checkout as a GitHub one. If you don't need that remote, remove it, as in `git remote remove upstream`.

### Claude Code can't use a self-hosted server's web API

These signs can mean that Claude Code can't use your GitLab or Bitbucket server's web API yet:

| Message | What to do |
| :- | :- |
| `gh can't read a pull request from this checkout` or `Claude can't see checks or comments on` | [Set up your server](/docs/en/ship-command#connect-a-self-hosted-server) from a terminal |
| `because it doesn't trust the server's certificate` | For example, your company's own certificate authority (CA) signed the server's certificate. Set [`NODE_EXTRA_CA_CERTS`](/docs/en/network-config#custom-ca-certificates) to its CA file, then restart Claude Code |

### /ship didn't commit or push by itself

If a message starts `/ship didn't commit or push by itself` or `Nothing pushed:`, the words after that give the cause. In VS Code and the Desktop app, the message starts `/ship didn't commit or push anything`. When you next type `/ship` or `/steward`, include any base branch that you named, as in `/ship origin/develop`.

| Message | What it means | What to do |
| :- | :- | :- |
| `A permission rule or a hook in this session applies` | A [permission rule](/docs/en/permissions#manage-permissions) asks about a command such as `git push`, or a [hook](/docs/en/hooks) on shell commands comes from a source such as managed settings, an agent, or a skill | If Claude offers to push after the review, accept, open the merge request or pull request, and type `/steward`. Otherwise, [push your branch yourself](/docs/en/ship-command#open-a-pull-request-yourself). Some hooks also [block a watch](#a-tool-rule-or-hook-blocks-a-watch) |
| `Claude Code's network settings, your organization's policy` | A setting or a policy stops the web API call, for example [the host in `sandbox.network.deniedDomains`](/docs/en/ship-command#where-your-gitlab-bitbucket-or-azure-devops-token-goes), or a [managed domain allowlist](/docs/en/settings-reference#sandbox-network-allowmanageddomainsonly) without `api.bitbucket.org` | For a network setting, change it if whoever set it agrees. Otherwise, [push your branch yourself](/docs/en/ship-command#open-a-pull-request-yourself) |
| `Nothing pushed: the sandbox is on` or `Claude Code's sandbox is on, and` | The [sandbox](/docs/en/sandboxing) blocks your code host or the watch | Take the step that the message gives, or [push your branch yourself](/docs/en/ship-command#open-a-pull-request-yourself) |
| `Claude Code's sandbox would stop the watch`, before v2.1.352 | For example, the [sandbox](/docs/en/sandboxing) is on and the session isn't in auto mode | If you aren't in auto mode, [switch to auto mode](/docs/en/permission-modes#switch-permission-modes), then run `/ship` again. Otherwise, [push your branch yourself](/docs/en/ship-command#open-a-pull-request-yourself) and follow its checks and comments on your host |
| `may land merge request` or `may land pull request` | Your merge request or pull request is already open, and the host may merge it by itself, as with auto-merge on | To keep it from merging without your newer work, turn off auto-merge on GitLab or cancel auto-complete on Azure DevOps. On bitbucket.org, remove the pull request from the merge queue. Then commit that work and run `git push <remote> <branch>` in your shell |
| `Couldn't reach`, or `didn't answer, or it has no branches yet` | For example, the host redirects your remote's address | Run `git ls-remote <remote>` in your shell. If it prints `warning: redirecting to` and an address, run `git remote set-url <remote>` with that address, then run `/ship` again. Otherwise, follow any steps in the message, or [push the branch yourself](/docs/en/ship-command#open-a-pull-request-yourself) |

If `/ship` goes to the review with no `/ship didn't commit or push` message and commits nothing, [push your branch](/docs/en/ship-command#open-a-pull-request-yourself). Causes include:

* A Claude Code version before v2.1.348
* A self-hosted server [whose web API Claude Code can't use](#claude-code-can’t-use-a-self-hosted-server’s-web-api), or for which you answered **No** or **Not now** to [the question about your server](/docs/en/ship-command#connect-a-self-hosted-server)
* A gitlab.com, bitbucket.org, or Azure DevOps remote whose address uses an SSH host alias. First switch the remote to its `https` address, ending in `.git` on GitLab.
* A new branch, if the clone has more than one remote or your [network settings](/docs/en/ship-command#where-your-gitlab-bitbucket-or-azure-devops-token-goes) block the host
* In VS Code or the Desktop app, a project [hook on shell commands](#a-tool-rule-or-hook-blocks-a-watch), if your branch is already on the remote. The hook also blocks `/steward` until you change it.
* A session with a [limited watch](#your-session-has-a-limited-watch), such as one that uses a Claude API key or Amazon Bedrock

### A watch misses checks or comments

These messages mean that Claude can't see a check or a comment, when `/ship` starts or during a [watch](/docs/en/ship-command#what-claude-does-during-a-watch). When you type `/steward` again, include any [arguments](/docs/en/ship-command#arguments-for-%2Fship-and-%2Fsteward) that you used.

| Message | What to do |
| :- | :- |
| `rejected your token`, `rejected your sign-in`, `refused access to this repository`, `refused git's saved`, or `refused your saved sign-in` | Follow the steps under that message to replace your [saved token](/docs/en/ship-command#sign-in-to-your-code-host), or type `/steward` to get them. Then retype the `/ship` or `/steward` command that first printed the message |
| `Watch its comments yourself` | Type `/steward` again in a terminal. On bitbucket.org, one cause is a token that lacks a scope, so [paste a new token](/docs/en/ship-command#sign-in-to-your-code-host) if you're asked for one |
| `Claude can't see checks or comments on` | Claude Code couldn't use the host's web API when the watch started. Type `/ship terms`. If it gives a cause, fix it, then type `/steward` again. For a self-hosted server, see [Claude Code can't use a self-hosted server's web API](#claude-code-can’t-use-a-self-hosted-server’s-web-api). On [a host of another kind](/docs/en/ship-command#connect-a-self-hosted-server), such as Gitea, watch checks and comments yourself |
| `Claude Code found no open` | Your branch needs exactly one open merge request or pull request, opened by the account of your [saved token](/docs/en/ship-command#sign-in-to-your-code-host) and not from a fork. If yours goes into another branch, type `/ship stop`, then `/steward origin/<branch>`. Otherwise, open one into the branch that the message names, or close the extra ones |

If Claude skips a reviewer's comments in a private repository on bitbucket.org or Azure DevOps, [allow that reviewer](/docs/en/ship-command#add-a-reviewer-or-a-review-bot).

### Claude skips a review bot's comments

To add a bot, type `/steward +` and its name. The name depends on your host:

* **GitHub**: its username, without `[bot]`
* **GitLab**: the username of a project member or GitLab Duo
* **bitbucket.org**: its display name, with spaces and punctuation removed. In a public repository, the bot has to be a default reviewer
* **Bitbucket Data Center**: the name at the end of its profile's web address
* **Azure DevOps**: its sign-in email address or account ID

### Your session has a limited watch

If your session [doesn't get `/ship`'s commit and push](/docs/en/ship-command#what-differs-by-code-host), [open the pull request yourself](/docs/en/ship-command#open-a-pull-request-yourself), then type `/ship`. The watch that follows resolves conflicts and pushes fixes. It doesn't support replies, resolving threads, re-runs, CI logs, optional Azure DevOps checks, or adding a reviewer or a bot.

On gitlab.com, bitbucket.org, and dev.azure.com, a limited watch can also read checks and new comments, unless the [HIPAA configuration](/docs/en/hipaa-setup) is applied or `CLAUDE_CODE_DISABLE_NONESSENTIAL_TRAFFIC` is set. For that, create a token on your host and save it in git. The watch also needs a terminal session, an HTTPS remote, and an open pull request at its start.

## No watch started

A watch is Claude's ongoing work on your pull request, which starts after `/ship`'s review or when you type `/steward`. In some cases, no watch starts and Claude says why. Its message can contain `/steward didn't start.`, `I can't watch`, or `is running on pull request`.

Fix the cause, then type one of these commands, with any base branch that you named:

* **`/ship`**: if the message says to run `/ship` again, or your branch on GitHub has no pull request
* **`/steward`**: in other cases, to start the watch with no second review. If your branch has no pull request, [open one](/docs/en/ship-command#open-a-pull-request-yourself) first

### Your pull request or branch isn't ready for a watch

Check the pull request and your checkout first:

| Cause | What to do |
| :- | :- |
| On GitHub, the branch has no pull request, and `/steward` doesn't open one | See [/ship committed or pushed nothing](#%2Fship-committed-or-pushed-nothing) |
| The pull request's branch isn't checked out in this session | Check it out |
| The pull request has a [PR Steward](/docs/en/pr-steward) label, such as `claude-pr-steward-watching` | To take over the pull request, [stop PR Steward](/docs/en/pr-steward-pull-requests#start-or-stop-pr-steward-on-one-pull-request) and pull the branch |

### A session setting blocks a watch

Some settings of the session keep a watch from starting:

| Cause | What to do |
| :- | :- |
| The session is in `bypassPermissions` mode | [Switch to a permission mode](/docs/en/permission-modes#switch-permission-modes) other than plan mode |
| `this session runs in the background` | Open a new terminal in the checkout that holds the branch, run `claude`, and type `/steward` there |
| A message about an entry `on your PATH`, such as `entry 2 of 9 on your PATH is empty (a stray colon)` | Take the entry out of `PATH`, or write it as a full path. Edit `PATH` in your shell's profile or Windows environment variables, and in any `env` block of your Claude Code settings that sets `PATH`. On native Windows, also remove the line that adds the entry, such as `./node_modules/.bin`, from any [hook](/docs/en/hooks#persist-environment-variables), `~/.bashrc`, or `~/.bash_profile`. Quit Claude Code, start it again from a new terminal, then type `/steward` |
| Your `PATH` holds a folder inside the checkout. This happens, for example, when you activate a Python virtual environment that's in the checkout, or start `claude` through `npx` or a package script | To start a session without that folder, run `deactivate` in your shell if you use a virtual environment, then start `claude` directly |

### A tool, rule, or hook blocks a watch

A watch on a GitHub pull request needs `gh`, `git commit`, and `git push`, and it doesn't start where a project's hook could approve commands:

| Cause | What to do |
| :- | :- |
| `gh` isn't installed or signed in | See [The GitHub CLI isn't ready](#the-github-cli-isn’t-ready) |
| `this gh is too old for a watch` | Update the GitHub CLI to 2.63 or later, then type `/steward` |
| A deny rule forbids a command that the watch needs, such as `git push` | Claude's message names the command and the settings that hold the rule. If whoever set it agrees, remove it there. To change a rule in managed settings, ask your administrator |
| The project sets a hook that could approve commands, for example a `PreToolUse` or `PermissionRequest` [hook](/docs/en/hooks) on shell commands in the checkout's `.claude/settings.json` | Follow the message, which names the file and says what to change |

### Cases where no watch can start

In these cases, `/ship` can still review your change:

* On native Windows, [Git for Windows](/docs/en/setup#install-on-native-windows) is missing or Claude Code is [older than v2.1.339](/docs/en/setup#update-claude-code)
* On GitHub, someone else opened the pull request
* On GitHub, you can't push to the repository that the pull request goes to, and another person has commented or reviewed. If this happens while a watch is running, the watch ends

## A watch stopped

A watch is Claude's ongoing work on your pull request, which starts after `/ship`'s review or when you type `/steward`. After one ends, look for a line that starts `Stopped watching`, which gives the reason.

To start the watch again, type the command that the line gives, if it gives one. To check whether a watch is still running, type [`/tasks`](/docs/en/ship-command#check-whether-a-watch-is-running) in a terminal session while Claude is idle.

Each reason in this table can follow "because" in the `Stopped watching` line:

| Reason | What happened |
| :- | :- |
| `the watch was cancelled`, or `its check-in was cancelled` | You pressed `Esc` or `Ctrl+C` at the prompt or while Claude was working, or stopped the task in `/tasks`. Claude's messages call its work on the pull request a check-in. An `Esc` that closes the `/tasks` list leaves a watch running |
| `the watch couldn't go on` | Type the command that the line gives. If the watch doesn't start, Claude says why |
| `a watch doesn't carry over when a session is resumed` | The process that ran the watch has ended, for example because you closed the terminal. Running `claude --continue` in your shell brings back the conversation without the watch |
| `you moved to another session` | `/clear`, `/resume`, or `/branch` can do that |
| `another loop took its place`, or `its check-ins were replaced` | You started a `/loop` |
| `your new command took over this session` | You ran `/ship` or `/steward` again |
| `a deny rule now blocks a command that the watch runs`, or `a deny rule now forbids a command that the watch runs` | To see the rule, type `/permissions` in a terminal session or look in your [settings files](/docs/en/settings#settings-files-and-who-they-affect). See [A tool, rule, or hook blocks a watch](#a-tool-rule-or-hook-blocks-a-watch) |
| `the watch reached its time limit` | About seven days passed |
| `Claude's last turn` or `the watch had no next check-in set` | Claude didn't set a next check-in during its last turn. For example, the turn ended in an error, or you declined a permission prompt. If the line says `Fix that first`, fix the error above it. To start the watch again, type the command that the line gives. Before v2.1.339, the line says `the watch stalled`, and before v2.1.331, `no next check-in was set` |
| `this session is in plan mode` | [Leave plan mode](/docs/en/permission-modes#switch-permission-modes), then type the command that the line gives |
| `this session runs in the background` | Open a new terminal in the checkout that holds the branch, run `claude`, and type the command that the line gives |
| `you asked` | You typed `/ship stop` or `/steward stop` |
| A reason that says what changed, such as `git's settings changed`, `git's settings for this repository changed`, or `one of Claude Code's settings, hooks, or skills for this project changed` | See [A file that the watch relies on changed](#a-file-that-the-watch-relies-on-changed) |
| `a file that gh, git, or /steward relies on changed` | See [A file that the watch relies on changed](#a-file-that-the-watch-relies-on-changed) |
| `a file that git or /steward relies on changed` | See [A file that the watch relies on changed](#a-file-that-the-watch-relies-on-changed) |

Where a row gives two wordings, the second is the one from before v2.1.331, unless the row names other versions.

`Nothing to stop. This session isn't watching a pull request`, or `No pull request is being watched in this session`, means that you typed `/ship stop` or `/steward stop` and no watch was running. Scroll up for a `Stopped watching` line.

### A file that the watch relies on changed

When something changes a file that `gh`, `git`, or `/steward` relies on, your watch ends. Check files such as these for changes:

* **Git's settings**: `git push -u`, `git branch -u`, and `git remote add` change them. An editor such as VS Code can also add a setting to `.git/config` when it opens the repository or you switch back to it
* **`.claude/settings.local.json`**: Claude Code writes it when you answer a permission prompt with "Yes, and don't ask again"

Review the change, then type the command that the `Stopped watching` line gives to start the watch again.

## Messages during a watch

These messages appear in your session during a watch:

| Message, or what you see | What to do |
| :- | :- |
| `Claude Code did not run this`, or `Not run · permission denied` | Claude tried a step, and a [limit on the watch](/docs/en/ship-command#what-claude-code-blocks-during-a-watch) or one of your rules or hooks refused it. The message also appears when the watch had already ended. Claude's messages call those limits "the fence" |
| `In this session there's a way around`, followed by `the watch's limits`, `these limits`, or `my limits` | A setting in your session, such as a rule, a hook, a plugin, or the sandbox, lets some commands past the [limits on the watch](/docs/en/ship-command#what-claude-code-blocks-during-a-watch). The text after the message names it. To see your rules, type `/permissions` in a terminal session or look in your [settings files](/docs/en/settings#settings-files-and-who-they-affect). To end the watch while you decide, type `/steward stop` |
| A line such as `1 comment not read (no write access, or a bot that you haven't named)` | Open the link in the message to read the comment that Claude skipped. If you agree with it, tell Claude what to change. To have Claude read comments from a bot, or from a reviewer in a private bitbucket.org or Azure DevOps repository, see [Add a reviewer or a review bot](/docs/en/ship-command#add-a-reviewer-or-a-review-bot) |
| `gh couldn't say where the pull request's head and base stand` | Claude Code refused one of Claude's pushes. To see `gh`'s own error, run `gh pr view` in your shell. Before v2.1.331, one cause is a GitHub CLI older than 2.63. Run `gh --version` in your shell to check. Update it, then type `/steward` to start the watch again |
| `A watch is on`, `The watch's limits still hold`, or `/ship is still starting` or the same for `/steward`, after you press `←` or type `/background` | Claude Code doesn't move a session to the background while a watch is on. To move it, first take the step that the message names, such as typing `/steward stop`, which ends the watch |
| `Claude resuming /loop wakeup` or `/steward --tend` in the session | Claude Code enters them when Claude checks the pull request during a watch. You can keep working as you are |
| `has stalled` | Claude has stopped checking. If the session stays idle, the watch ends within an hour. If you see `Fix that first` in the message, fix the error above it. To restart the watch, type the command in the message, such as `/steward 41` |
| `is waiting. Claude's last turn` or `is still waiting on an error` | If the message says that a sign-in or access failed, [look up the error above it](/docs/en/errors) and fix that first. To retry now, send Claude a message, which [can lift the watch's limits for that turn](/docs/en/ship-command#when-a-watch-can-lead-to-a-merge) |
| `terminal prompts disabled` or `Cannot prompt because user interactivity has been disabled` | Git needed a sign-in for the remote and couldn't ask you for one. [Save a git sign-in for a watch](#save-a-git-sign-in-for-a-watch) |

### Save a git sign-in for a watch

If git can't ask you for a sign-in during a watch, save one that git can use without asking. Open a second terminal in your checkout, then run the shell commands for your message and host:

* **`terminal prompts disabled` on GitHub**: run `gh auth setup-git`, which sets up git to use your `gh` sign-in for all your repositories on GitHub
* **`Cannot prompt because user interactivity has been disabled`**: git already has a credential helper, so run `git push --dry-run --no-verify origin HEAD` and sign in when git asks

If you see `terminal prompts disabled` on a host other than GitHub, take these steps in that terminal to save a sign-in:

1. Run `git config credential.helper` to check for a credential helper.
2. If it prints nothing or `cache`, follow `git help credentials` to set up a helper that keeps your sign-in. Git's `store` helper saves it unencrypted on disk.
3. Run `git push --dry-run --no-verify origin HEAD` and sign in when git asks.

When you run `gh auth setup-git` or set up a helper, [the watch ends](#a-file-that-the-watch-relies-on-changed). To restart a watch that ended, type `/steward` at the Claude Code prompt and repeat any `+botname` or base branch that you named.

## Pull request results that you didn't expect

Start here when `/ship` ran, and something on your code host or in your repository surprised you:

| What you see | Why, and what to do |
| :- | :- |
| The pull request's title, or the commit message, is a line such as `Update greet.py and 1 more` | `/ship` falls back to that line when Claude can't write one from the session's conversation, for example in a session where you didn't discuss the change. Edit the title and description on your code host. Next time, run `/ship` in the session where you made the change, or commit your work yourself first, on a branch other than the default branch |
| Claude pushed commits or answered a reviewer before you saw them | In auto mode, or where your rules or the sandbox allow a command, a watch works that way. See [Ask Claude to check with you first](/docs/en/ship-command#ask-claude-to-check-with-you-first) |
| New uncommitted changes didn't reach the open pull request | See [Your pull request is already open](#your-pull-request-is-already-open) |
| `Not in the commit:`, followed by a file such as `CLAUDE.md` or a GitHub Actions workflow | To add the file to the pull request, commit it on the pull request's branch once the pull request is open. Then [run `git push origin <branch>`](/docs/en/ship-command#keep-working-while-a-watch-runs) in your shell |
| `git pull` or `git push` asks for an upstream branch | `/ship` sets no upstream. Name the remote and branch, as in `git push origin <branch>`. Setting an upstream changes git's settings, which [ends a running watch](/docs/en/ship-command#keep-working-while-a-watch-runs) |

## A custom /ship or /steward command stopped loading

You can see these messages when a custom skill or command uses a name that the built-in commands reserve, such as `ship`, `ship-local`, or `steward`:

| Message | What to do |
| :- | :- |
| `to use your /ship, turn ship-local off in skillOverrides`, or another line that starts `to use your /ship` or `to use your /steward` | Your custom skill or command didn't load. [Keep its name and turn off the built-in one](#keep-a-custom-%2Fship-or-%2Fsteward-without-renaming), or rename it and restart Claude Code |
| Before v2.1.346, `Not loaded: your /ship`, `Not loaded: a custom /ship`, or `Not loaded: custom /ship, /steward` | Rename the custom skill or command, then restart Claude Code |
| `Nothing started. A custom /ship isn't loaded`, or the same for `/steward` | To run the built-in command, type the same line again. To run the custom one, rename it, then restart Claude Code |

Leave a repository's `.claude/skills/steward/SKILL.md` as it is, because [PR Steward](/docs/en/pr-steward) and [the watch](/docs/en/ship-command#save-instructions-for-watches-in-a-repository) read it as instructions. That file doesn't cause these messages. If a message is about a custom `/steward`, look for another skill or command with that name.

### Keep a custom /ship or /steward without renaming

If you've already created your own skill or command called `/ship` or `/steward` and don't want the built-in versions to override it, you can turn them off.

1. Remove any [`skillOverrides`](/docs/en/settings-reference#skilloverrides) entry that turns off your own command, such as `"ship": "off"`.

2. Turn off the built-in commands in one of these ways:

   * **Only `/ship`**: the built-in command's name in settings is `ship-local`. Set `"ship-local": "off"` under `skillOverrides` in a [settings file](/docs/en/settings#settings-files-and-who-they-affect). Requires Claude Code v2.1.333 or later
   * **Both `/ship` and `/steward`**: in Claude Code v2.1.331 or later, set the `CLAUDE_CODE_DISABLE_SHIP` environment variable. Add this [`env`](/docs/en/settings-reference#env) entry to your [user settings file](/docs/en/settings#settings-files-and-who-they-affect), or to a project's `.claude/settings.json` for everyone who starts sessions in its top folder:

     ```json theme={null}
     {
       "env": {
         "CLAUDE_CODE_DISABLE_SHIP": "1"
       }
     }
     ```

3. Restart Claude Code.

To check that your command loaded, type `/` at the Claude Code prompt and look for its description or first line.

If your command is named `steward` and the repository has a `.claude/skills/steward/SKILL.md` file, check [which one runs](/docs/en/skills#resolve-skills-that-share-a-name).

## Related resources

* [`/ship` and `/steward`](/docs/en/ship-command): what the commands do, how to run them, and what limits Claude during a watch
* [Permission modes](/docs/en/permission-modes): auto mode and the other permission modes
* [Hooks](/docs/en/hooks): the `PreToolUse` and `PermissionRequest` hooks