# Extend Claude with skills
Source: https://code.claude.com/docs/en/skills

Create, manage, and share skills to extend Claude's capabilities in Claude Code. Includes custom commands and bundled skills.

Skills extend what Claude can do. Create a `SKILL.md` file with instructions, and Claude adds it to its toolkit. Claude uses skills when relevant, or you can invoke one directly with `/skill-name`.

Create a skill when you keep pasting the same instructions, checklist, or multi-step procedure into chat, or when a section of CLAUDE.md has grown into a procedure rather than a fact. Unlike CLAUDE.md content, a skill's body loads only when it's used, so long reference material costs almost nothing until you need it.

> [!NOTE]
>
> For built-in commands like `/help` and `/compact`, and bundled skills like `/debug` and `/code-review`, see the [commands reference](/docs/en/commands).
>
> **Custom commands have been merged into skills.** Your existing `.claude/commands/` files keep working. Claude can invoke them without you typing the command. Edit a command to stop Claude from invoking it on its own, or convert a command that needs more than one file to a skill:
>
> * **Stop Claude from invoking a command on its own**: add [`disable-model-invocation: true`](#control-who-invokes-a-skill) to the command file's [frontmatter](#frontmatter-reference)
> * **Add [supporting files](#add-supporting-files) such as scripts**: convert the command to a skill. For example, move `.claude/commands/deploy.md` to `.claude/skills/deploy/SKILL.md`. The [folder name becomes the command](#how-a-skill-gets-its-command-name), so you still type `/deploy`.

Claude Code skills follow the [Agent Skills](https://agentskills.io) open standard, which works across multiple AI tools. Claude Code extends the standard with additional features like [invocation control](#control-who-invokes-a-skill), [subagent execution](#run-skills-in-a-subagent), and [dynamic context injection](#inject-dynamic-context). See [Using skill frontmatter outside Claude Code](#using-skill-frontmatter-outside-claude-code) for which frontmatter fields are part of the standard and which are Claude Code extensions.

## Bundled skills

Claude Code includes a set of bundled skills, such as `/doctor`, `/code-review`, `/batch`, `/debug`, `/loop`, and `/claude-api`. Bundled skills are prompt-based: they give Claude detailed instructions and let it orchestrate the work using its tools. Most built-in commands instead execute fixed logic directly.

You invoke a bundled skill by typing `/` followed by the skill name. Claude invokes some bundled skills automatically when relevant.

Most bundled skills are available in every session. A few depend on a specific feature: `/workflow-authoring`, for example, is available only when [dynamic workflows](/docs/en/workflows) are enabled.

To turn bundled skills off, use the [`disableBundledSkills`](/docs/en/settings-reference#disablebundledskills) setting.

> [!NOTE]
>
> The [`/doctor`](/docs/en/commands#all-commands) setup checkup stays typable when `disableBundledSkills` is on. To hide it, set the `DISABLE_DOCTOR_COMMAND` environment variable or a [`skillOverrides`](#override-skill-visibility-from-settings) entry of `"doctor": "off"`.

Bundled skills are listed alongside built-in commands in the [commands reference](/docs/en/commands), marked **Skill** in the Purpose column.

### Check your setup with `/doctor`

Run `/doctor` at the Claude Code prompt for a setup checkup that diagnoses issues and can fix them. Claude reports its findings first and asks for confirmation before changing anything. The checkup covers these areas:

* **Installation health**: duplicate or leftover installs, `PATH` problems, unparseable settings files, and whether a newer version is available on your [release channel](/docs/en/setup#configure-release-channel)
* **Extensions**: unused skills, MCP servers, and plugins compared with their context cost, and slow [hooks](/docs/en/hooks)
* **`CLAUDE.md` files**: local `CLAUDE.md` files that duplicate checked-in ones, checked-in [`CLAUDE.md` content Claude could derive from the codebase](/docs/en/memory#my-claude-md-is-too-large), and the always-loaded guidance that remains, which Claude offers to migrate into skills and nested `CLAUDE.md` files that load on demand
* **Permissions**: an offer to make [auto mode](/docs/en/permissions#permission-modes) your default permission mode and to [pre-approve](/docs/en/permissions) read-only commands that keep getting denied
* **Usage**: on a Pro, Max, Ultra, Team, or Enterprise plan, the [changes `/usage` recommends](/docs/en/costs#plan-usage-breakdown) to lower your plan usage, measured over the last 7 days. Claude proposes the changes it can make itself and reports the rest as advice, such as a command for you to run. The usage check requires Claude Code v2.1.305 or later, and `/doctor` leaves it out while [Remote Control](/docs/en/remote-control) is connected.

For read-only installation diagnostics without starting a session, run `claude doctor` in your terminal instead.

To audit your instructions rather than your setup, run `/doctor prompt-audit` at the Claude Code prompt. Claude [checks your `CLAUDE.md` files, skills, and other configuration](/docs/en/memory#audit-your-instruction-files) for outdated or conflicting instructions instead of running the checkup. The `prompt-audit` subcommand requires Claude Code v2.1.283 or later.

### Run and verify your app

Three bundled skills work together to launch your app and confirm changes against the running app instead of tests alone:

| Skill | Purpose |
| :- | :- |
| `/run` | Launch and drive your app to see a change working |
| `/verify` | Build and run your app to confirm a code change does what it should, without falling back to tests or type checks |
| `/run-skill-generator` | Teach `/run` and `/verify` how to build and launch your project |

`/run` and `/verify` work without setup. They infer the launch from your project type (CLI, server, TUI, browser-driven) and from what's in your README, `package.json`, or `Makefile`. That inference gets unreliable for projects that need anything beyond a standard launch: a database, an env file, a graphical session, a multi-step build.

`/run-skill-generator` records the recipe instead. It gets your app running from a clean environment, captures what worked (the install commands, the env vars, the launch script), and commits it as a per-project skill at `.claude/skills/run-<name>/`. After that, `/run`, `/verify`, and any other agent in the repo follow the recorded recipe instead of rediscovering it. Run `/run-skill-generator` once per project, and again if the build or launch process changes.

`/verify` can also record its own recipe. When it has to build and drive your app without a recorded recipe, it writes what worked to `.claude/skills/verify/SKILL.md` at the repo root, or in the touched package directory in a monorepo, so later runs and other agents follow the same steps. At the repo root, the recorded skill replaces the bundled `/verify`.

Claude edits the recorded file only when it steered a run wrong, such as a command that failed or a missing step, so you can commit the file without per-session diffs.

### Run your checks before each commit

When a session starts with a skill named `verify` or `simplify` in place, Claude Code's commit instructions tell Claude to run it right before each commit, except for changes to docs or tests. This requires Claude Code v2.1.286 or later. Claude gets that instruction when these conditions hold at the start of the session:

* **Location**: the skill, or a `.claude/commands/` file with the same name, loads from the enterprise, personal, or project [location](#where-skills-live). Bundled skills, plugin skills, and skills from your claude.ai account don't count.
* **Invocation**: Claude can invoke the skill. If you've [stopped Claude from invoking it](#control-who-invokes-a-skill), for example with `disable-model-invocation: true`, Claude doesn't get the instruction.
* **Git instructions**: you haven't turned off [`includeGitInstructions`](/docs/en/settings-reference#includegitinstructions). Turning it off removes this instruction together with the rest of the built-in commit and PR instructions.

### Work on Claude API projects

The bundled `/claude-api` skill loads [Claude API](https://platform.claude.com/docs/en/api/overview) and [Managed Agents](https://platform.claude.com/docs/en/managed-agents/overview) reference material for your project's language. Claude also activates it automatically when your code imports `anthropic` or `@anthropic-ai/sdk`.

To start one of the skill's workflows, type a subcommand after the skill name at the Claude Code prompt, for example `/claude-api migrate`. The table lists what each subcommand does and the earliest Claude Code version that includes it. `migrate` and `managed-agents-onboard` predate v2.1.221, the oldest version the table tracks.

| Subcommand | What it does | Minimum version |
| :- | :- | :- |
| `migrate` | Update your existing Claude API code to a newer model | Earlier than v2.1.221 |
| `upgrade` | Upgrade your project's Anthropic SDK to a new major version and update your code for its breaking changes | v2.1.236 or later |
| `api-version` | Update your Claude API code for a newer [API version](https://platform.claude.com/docs/en/api/versioning), then switch your requests to that version | v2.1.307 or later |
| `managed-agents-onboard` | Walk through creating a new Managed Agent | Earlier than v2.1.221 |
| `managed-agents-onboard <url>` | Build the Managed Agent that the page at the URL describes, such as a page in the [Managed Agents docs](https://platform.claude.com/docs/en/managed-agents/overview) | v2.1.290 or later |
| `managed-agents-onboard <quickstart-name>` | Build one of the Console's quickstart templates, such as `deep-researcher`. If you give one word that isn't a template name, Claude lists the valid names | v2.1.290 or later |
| `managed-agents-secure [<agent-id>]` | Read the settings of one Managed Agent and report where they match the [Secure your Managed Agents deployment](https://platform.claude.com/docs/en/managed-agents/secure-deployment) guide or differ from it. Requires the [`ant` CLI](https://platform.claude.com/docs/en/cli-sdks-libraries/cli/quickstart) | v2.1.304 or later |
| `prompt-audit` | Flag instructions written for older models in your prompts, skills, and tool descriptions and propose fixes as a diff | v2.1.221 or later |
| `harness-audit` | Flag context management and other agent harness code written for older models and propose fixes as a diff | v2.1.335 or later |
| `cost-optimize` | Profile where your project's Claude API spend goes and propose savings from options such as prompt caching, trimming unneeded input and output tokens, batch processing, effort, and model choice, one change at a time | v2.1.247 or later |
| `latency-optimize` | Find where the time goes in your existing Claude API code and propose changes that reduce how long people wait | v2.1.319 or later |
| `build-eval` | Build an eval set for your Claude-powered app | v2.1.259 or later |
| `hillclimb` | Iteratively improve your app against an existing eval | v2.1.259 or later |
| `preserved-thinking-migration` | Find the edits your integration makes to earlier turns, its system prompt, or its tool list that invalidate [preserved thinking](https://platform.claude.com/docs/en/build-with-claude/preserved-thinking) blocks, measure how much reasoning each one drops, and propose fixes one at a time, re-measuring after each change | v2.1.282 or later |

## Getting started

### Create your first skill

This example creates a skill that summarizes the uncommitted changes in your git repository and flags anything risky. It pulls the live diff into the prompt before Claude reads it, so the response is grounded in your actual working tree rather than what Claude can guess from open files. Claude loads the skill automatically when you ask about your changes, or you can invoke it directly with `/summarize-changes`.

**1. Create the skill directory**

Create a directory for the skill in your personal skills folder. Personal skills are available across all your projects.

```bash theme={null}
mkdir -p ~/.claude/skills/summarize-changes
```

**2. Write SKILL.md**

Every skill needs a `SKILL.md` file with two parts: YAML frontmatter between `---` markers that tells Claude when to use the skill, and markdown content with the instructions Claude follows when the skill runs. The directory name, or the frontmatter `name` when you set one, becomes the command you type, and the `description` helps Claude decide when to load the skill automatically.

Save this to `~/.claude/skills/summarize-changes/SKILL.md`:

```yaml theme={null}
---
description: Summarizes uncommitted changes and flags anything risky. Use when the user asks what changed, wants a commit message, or asks to review their diff.
---

## Current changes

!`git diff HEAD`

## Instructions

Summarize the changes above in two or three bullet points, then list any risks you notice such as missing error handling, hardcoded values, or tests that need updating. If the diff is empty, say there are no uncommitted changes.
```

The `` !`git diff HEAD` `` line uses [dynamic context injection](#inject-dynamic-context): Claude Code runs the command and replaces the line with its output before Claude sees the skill content, so the instructions arrive with the current diff already inlined.

**3. Test the skill**

Open a git project, make a small edit to any file, and start Claude Code by running `claude`. You can test the skill two ways.

**Let Claude invoke it automatically** by asking something that matches the description:

```text theme={null}
What did I change?
```

**Or invoke it directly** with the skill name:

```text theme={null}
/summarize-changes
```

Either way, Claude should respond with a short summary of your edit and a list of risks.

## Choose where skills load

Where you save a skill decides which sessions load it. Save it under your home directory to get it in every project, commit it to a repository to share it with everyone who works there, or distribute it through a plugin or managed settings to reach a whole team.

| Location | Path | Loads in |
| :- | :- | :- |
| Enterprise | `.claude/skills/<skill-name>/SKILL.md` in the [managed settings directory](/docs/en/managed-settings#delivery-mechanisms) | All users on machines where your organization deploys it |
| Personal | `~/.claude/skills/<skill-name>/SKILL.md` | All your projects on this machine, but not [Cowork or cloud sessions](#skills-in-cowork-and-cloud-sessions) |
| Project | `.claude/skills/<skill-name>/SKILL.md` | Sessions in this repository. For a project's cloud threads, check [which threads load it](/docs/en/claude-projects#what-threads-pick-up-from-your-repositories). Commit it so your team gets it too |
| Nested | `<subdir>/.claude/skills/<skill-name>/SKILL.md` | Sessions started in or below `<subdir>`. A session started above it can load the skill once Claude works on files there. See [monorepos and subdirectories](#discovery-from-parent-and-nested-directories). For a project's cloud threads, check [which threads load it](/docs/en/claude-projects#what-threads-pick-up-from-your-repositories) |
| Additional directory | `.claude/skills/<skill-name>/SKILL.md` in a directory you pass with `--add-dir` | That session. See [directories outside the project](#skills-from-additional-directories) |
| Plugin | `<plugin>/skills/<skill-name>/SKILL.md` | Wherever the [plugin](/docs/en/plugins/overview) is enabled, as `/plugin-name:skill-name` |
| claude.ai account | Skills enabled for your claude.ai account | Cowork sessions, cloud sessions, and terminal sessions where you sign in with that account. See [Skills synced from claude.ai](#how-synced-skills-behave) |

Skill folders also follow these rules:

* **Symlinked folders**: a `<skill-name>` entry in the enterprise, personal, or project location can be a symlink to a directory elsewhere on disk. Claude Code reads `SKILL.md` from the target and loads the skill once even if several locations point at the same target. Plugin skills [handle symlinks differently](/docs/en/plugins/host-marketplace#share-files-within-a-marketplace-with-symlinks).
* **Reserved name `synced`**: don't name a skill folder `synced`, in any capitalization. Claude Code uses `~/.claude/skills/synced/` for [skills downloaded from claude.ai](#where-synced-skills-load) and skips a skill you author at that name in the enterprise, personal, and project locations.
* **Reserved name `anthropic-skills`**: outside a plugin, a skill folder or command file whose name is `anthropic-skills` or starts with `anthropic-skills:` doesn't load. See [Names reserved for synced skills](#names-reserved-for-synced-skills).
* **Characters in the name**: outside a plugin, a skill folder doesn't load when its name has a character such as a zero-width space or `<`. See [Characters a skill name can't hold](#characters-a-skill-name-cant-hold).
* **Command files**: a Markdown file in `.claude/commands/` is the older format and still works. It supports the same [frontmatter](#frontmatter-reference) except `name` and `paths`. To find the name you type to invoke it, see [How a skill gets its command name](#how-a-skill-gets-its-command-name). Prefer a skill for new work, since skills also support [supporting files](#add-supporting-files).
* **Skill folder as a plugin**: add a `.claude-plugin/plugin.json` to a personal or project skill folder and Claude Code can load it as a [plugin](/docs/en/plugins/loading#plugins-shared-through-a-repository) named `<name>@skills-dir` with its own agents, hooks, and MCP servers. In a project's `.claude/skills/`, this requires accepting the workspace trust dialog first, and in either location it requires that your administrator hasn't [blocked skills-directory plugins](/docs/en/plugins/loading#skills-directory-plugins-blocked-by-managed-settings).

### Load skills in monorepos and subdirectories

Claude Code loads project skills from `.claude/skills/` in the directory where you start it and in every parent directory up to the repository root, so starting in `packages/frontend/` still picks up skills defined at the root. When you [move the session with `/cd`](/docs/en/permissions#move-the-session-to-another-directory) on v2.1.246 or later, Claude Code adds the new directory's project skills.

In a session running in a linked [git worktree](/docs/en/worktrees) that you created with `--worktree` or `git worktree add`, Claude Code searches parent directories only up to the worktree root. On Claude Code v2.1.277 or later, when the worktree checkout has no `.claude/skills` directory at its root, Claude Code loads the main checkout's project skills instead. See [What worktrees share with the main checkout](/docs/en/worktrees#what-worktrees-share-with-the-main-checkout).

Skills in a `.claude/skills/` directory below where you started don't load at startup. They load the first time Claude reads or edits a file in that subdirectory and stay available for the rest of the session. Until then they don't appear in the `/` menu and you can't invoke them by name. To load them sooner, run `/add-dir` with the subdirectory's path, which requires Claude Code v2.1.257 or later. For a worktree session that you start from the desktop app, see [What worktrees share with the main checkout](/docs/en/worktrees#what-worktrees-share-with-the-main-checkout).

> [!NOTE]
>
> While the [sandbox](/docs/en/sandboxing) is on, and until you restart after turning it off, nested skills don't load when Claude works on files in their subdirectory. To use them, start Claude Code in the subdirectory or run `/cd` with its path.

If you see `that repository isn't trusted yet`, Claude Code skipped the skills in another git repository, such as a submodule or a clone inside your project. To use them, [trust that repository](/docs/en/permissions#how-workspace-trust-works) separately from your project.

#### Run a same-named skill from a subdirectory

When a nested skill's directory name matches another skill's name, both stay available. With a `deploy` skill at the repository root and another in `apps/web/.claude/skills/`:

* `/deploy` runs the root skill. Claude Code also lists the directory-qualified variants for Claude, with an instruction to invoke the one whose directory holds the files it's working on, so the nested skill still applies to work in `apps/web/`.
* `/apps/web:deploy` runs the nested skill on its own. Its description names the directory it applies to.

### Load skills from a directory outside the project

When you add a directory with `--add-dir` or `/add-dir`, Claude Code loads the skills in that directory's `.claude/skills/`, along with its `.claude/commands/` and `.claude/agents/`. Directories the Agent SDK adds through [`additionalDirectories`](/docs/en/agent-sdk/typescript#options) in TypeScript or [`add_dirs`](/docs/en/agent-sdk/python#claudeagentoptions) in Python load the same way, because the SDK passes them as `--add-dir`. If you list a directory under `permissions.additionalDirectories` instead, see [how to load its skills](/docs/en/permissions#load-skills-from-a-listed-directory).

Claude Code watches `.claude/skills/` in a directory you pass with `--add-dir` at launch, as [Edit a skill during a session](#live-change-detection) describes. It doesn't watch the added directory's `.claude/commands/` or `.claude/agents/`, so restart the session after changing a file there.

These loads depend on the `project` [setting source](/docs/en/agent-sdk/claude-code-features#control-filesystem-settings-with-settingsources), which is on by default. A [`strictPluginOnlyCustomization`](/docs/en/settings-reference#strictpluginonlycustomization) policy, [bare mode](/docs/en/headless#start-faster-with-bare-mode), and [`--safe-mode`](/docs/en/cli-reference#cli-flags) each restrict them further, as those pages describe. See [Additional directories grant file access, not configuration](/docs/en/permissions#additional-directories-grant-file-access-not-configuration) for the full table of what an added directory loads, including `CLAUDE.md` and plugin settings.

#### Run a same-named skill from an added directory

An added directory's skill gets a prefix when its folder name clashes with an enterprise, personal, or project skill, or one in a directory added earlier. To run it, type `/<prefix>:<skill-name>` at the Claude Code prompt. The `/` menu lists the skill under its prefixed name, and [How a skill gets its command name](#how-a-skill-gets-its-command-name) describes where the prefix comes from. That name requires Claude Code v2.1.309 or later.

For example, with `--add-dir ../cli` and a `verify` skill in both your project and `../cli`:

* `/verify` runs your project's skill
* `/cli:verify` runs the skill from `../cli`

### Resolve skills that share a name

When two skills share a directory or file name, where each one came from decides which one `/name` runs. For a name set by the frontmatter `name` field, see [How a skill gets its command name](#how-a-skill-gets-its-command-name).

| Same name in | Which one runs |
| :- | :- |
| Two of enterprise, personal, and project | Enterprise over personal, and personal over project. With `deploy` in both `~/.claude/skills/` and the project's `.claude/skills/`, `/deploy` runs the personal one |
| Any of those locations and a [bundled skill](#bundled-skills) | Your skill, unless Claude Code reserves the name. A project `doctor` skill replaces `/doctor`, and the alias `/checkup` still runs the bundled skill. To confirm yours loaded in a local terminal session, look for it in `/skills`, which omits bundled skills |
| Any of those locations and a [built-in command](/docs/en/commands) | In a local terminal session, your skill can replace the built-in command, but not its aliases. A project `usage` skill replaces `/usage`, and the built-in alias `/cost` still runs the built-in command |
| A skill and a file in `.claude/commands/` | The skill |
| A skill or command of yours named `ship`, `ship-local`, or `steward` | Where `/ship` is available, the bundled `/ship` or `/steward`. Claude Code [doesn't load yours](/docs/en/ship-command-troubleshooting#a-custom-%2Fship-or-%2Fsteward-command-stopped-loading) |
| A project-root skill and a nested skill | Both load. See [monorepos and subdirectories](#discovery-from-parent-and-nested-directories) |
| An enterprise, personal, or project skill and a skill in an [added directory outside the project](#skills-from-additional-directories) | The enterprise, personal, or project skill, while the added directory's skill runs under a prefixed name. See [run a same-named skill from an added directory](#run-a-same-named-skill-from-an-added-directory) |
| Two [added directories](#skills-from-additional-directories) outside the project | The skill from the directory added first, in `--add-dir` or `/add-dir` order. The other runs under a [prefixed name](#run-a-same-named-skill-from-an-added-directory) |
| A plugin skill and a skill at any of the locations above | Both load, because plugin skills are namespaced as `/plugin-name:skill-name` |
| Any of the above and a skill [synced from your claude.ai account](#how-synced-skills-behave) | See [When a synced skill name matches another command](#when-a-synced-skill-name-matches-another-command) |

### Use skills in Cowork and cloud sessions

[Cowork](https://claude.com/product/cowork) sessions and [cloud sessions](/docs/en/cloud-environments#what-carries-over-from-your-setup), including [cloud scheduled tasks](/docs/en/routines), don't read `~/.claude/skills/` on your machine. Both interactive and scheduled Cowork sessions load the skills enabled for your claude.ai account, synced at session start. Manage those skills at [claude.ai/customize/skills/yours](https://claude.ai/customize/skills/yours).

If a skill exists only in `~/.claude/skills/` on your machine, Claude Code reports that the skill was not found when a [cloud scheduled task](/docs/en/routines) invokes it. This happens because each run starts as a fresh cloud session. You can make a personal skill available in these sessions through your claude.ai account or the repository:

* For Cowork sessions, cloud sessions, and cloud threads in a [project](/docs/en/claude-projects#what-threads-pick-up-from-your-repositories), enable the skill for your claude.ai account. [Some sessions in a self-hosted environment](/docs/en/self-hosted-environments-configuration#how-each-session’s-config-is-assembled) don't load your account's skills.
* For cloud sessions, you can instead commit the skill to the repository's `.claude/skills/`. For a project, check [which threads load it](/docs/en/claude-projects#what-threads-pick-up-from-your-repositories). Plugins enabled only in your user settings [don't load in cloud sessions](/docs/en/cloud-environments#what-carries-over-from-your-setup).

[Desktop scheduled tasks](/docs/en/desktop-scheduled-tasks) run locally on your machine, so they do load `~/.claude/skills/`.

### Skills synced from claude.ai

This section applies to you if you use Cowork or cloud sessions, or sign in to Claude Code in your terminal with a claude.ai account. In those sessions, Claude Code loads the skills enabled for your claude.ai account, with no setup on your part, as [Where synced skills load](#where-synced-skills-load) describes. Those skills include the ones you create or turn on in your claude.ai settings, skills your organization provides there, and Anthropic's built-in skills such as `pdf` and `xlsx`.

Claude Code downloads a synced skill from your account rather than reading a file you wrote on the machine where the session runs, so it applies rules to synced skills that don't apply to the skills you store in the [skills locations](#where-skills-live).

#### Where synced skills load

How you get the skills enabled for your claude.ai account depends on the session:

* **Cowork and cloud sessions**: Claude Code loads the skills, and [Skills in Cowork and cloud sessions](#skills-in-cowork-and-cloud-sessions) says how to choose which skills those sessions get.
* **Terminal sessions**: Claude Code syncs the skills in sessions where you sign in with your claude.ai account. When the session starts, Claude Code downloads your account's skills in the background. Syncing in terminal sessions requires Claude Code v2.1.273 or later.

A short [non-interactive](/docs/en/headless) run can finish before a newly added skill downloads, in which case a later session downloads it. On a machine that hasn't synced your skills before, set [`CLAUDE_CODE_SYNC_SKILLS`](/docs/en/env-vars#variables) to `1` to make the run wait for the skill list before it answers the prompt.

To sync skills without [`CLAUDE_CODE_SYNC_SKILLS`](/docs/en/env-vars#variables), a terminal session needs both of these:

* A `/login` sign-in with your claude.ai account
* [Feature-flag fetching](/docs/en/env-vars#features-that-need-feature-flag-fetching). If you set only `DISABLE_TELEMETRY` or `DO_NOT_TRACK`, which turn fetching off, you can still sync on v2.1.341 or later. You can't sync if you also point `ANTHROPIC_BASE_URL` at a host other than Anthropic's

Without `CLAUDE_CODE_SYNC_SKILLS`, a terminal session doesn't sync skills when a [profile or federation credential](/docs/en/authentication#anthropic-profiles-and-federation-credentials) ranks above your login or you set `ANTHROPIC_AUTH_TOKEN`, `CLAUDE_CODE_OAUTH_TOKEN`, or `apiKeyHelper`. With or without `CLAUDE_CODE_SYNC_SKILLS`, terminal sessions that don't sync include:

* A session with only `CLAUDE_CODE_OAUTH_TOKEN` and no account in `~/.claude.json`, or with no claude.ai credential, such as one with only an API key
* A [Claude apps gateway](/docs/en/claude-apps-gateway) session, one on a [third-party provider](/docs/en/third-party-integrations) such as Amazon Bedrock, or one where you set `CLAUDE_CODE_DISABLE_NONESSENTIAL_TRAFFIC`
* A session in [bare mode](/docs/en/headless#start-faster-with-bare-mode) or one you start with `--safe-mode`
* A session where managed settings [lock skills to plugin sources](/docs/en/settings-reference#strictpluginonlycustomization-skills), or one you start with a [`--setting-sources`](/docs/en/cli-reference#cli-flags) list that omits `user`

If you sign in with `/login` during a session, restart Claude Code to start syncing.

Claude Code downloads synced skills and never uploads them. If you or Claude edit a file under `~/.claude/skills/synced/`, the change isn't saved to your claude.ai account, and a later sync can overwrite or remove it. To change a synced skill, update it on claude.ai; the next sync downloads the new version.

To see which skills synced, run `/skills`. The menu lists them under `claude.ai sync`.

Some of Anthropic's skills, such as `pdf` and `xlsx`, always sync. For the rest, turn a skill on or off in your skills settings on claude.ai to change whether it syncs.

#### Turn off skill sync

To stop downloading your claude.ai skills in a machine's terminal sessions, set [`syncClaudeAiSkills`](/docs/en/settings-reference#syncclaudeaiskills) to `false` in your user settings. An organization can set the same key in [managed settings](/docs/en/managed-settings).

To stop syncing for everyone, an organization can turn off the **Plugins and skills** setting on claude.ai. The downloaded skills then stop loading and move to a [`.trash/` folder](/docs/en/claude-directory#cleaned-up-automatically), where you can recover the files until Claude Code deletes them.

#### When a synced skill name matches another command

To run a skill synced from claude.ai that has the same name as another command, type `/` followed by the skill's full name, such as `/anthropic-skills:pdf` for Anthropic's `pdf` skill. To find the full name, open `/skills` in your terminal and look at the skill's row labeled `claude.ai sync`.

If you type the shared name, `/<name>`, in your terminal, commands such as these run instead of the synced skill:

* A built-in command or a [bundled skill](#bundled-skills)
* A skill at any [local level](#where-skills-live) or a file in `.claude/commands/`

Claude Code labels synced skills so you can tell where they came from. The `/skills` menu and `/context` group synced skills under `claude.ai sync`, and the `/` command menu marks them as coming from claude.ai.

A name that differs only by a look-alike letter from another alphabet counts as a different name, and the `claude.ai sync` label is how you tell the two apart.

#### Names reserved for synced skills

Claude Code reserves the name `anthropic-skills`, and names that start with `anthropic-skills:`, for skills synced from your claude.ai account. A skill, custom command, or [saved workflow](/docs/en/workflows#save-the-workflow-for-reuse) that uses one of these names outside a plugin doesn't load. A [startup notice](/docs/en/errors#a-skill-command-or-workflow-wasnt-loaded-because-its-name-is-reserved) names the first item to rename or edit.

#### How Claude Code handles the frontmatter of a synced skill

Claude Code applies two rules to a synced skill's frontmatter:

* The skill's [`allowed-tools` field](#pre-approve-tools-for-a-skill) applies in terminal, VS Code, and Agent SDK sessions on your machine. If your organization turns on the `allowManagedPermissionRulesOnly` setting, the field [doesn't apply](#when-only-managed-permission-rules-apply).
* Claude Code sanitizes the display text the skill supplies, such as its description. It removes control characters, and in text that reaches Claude, such as the description, it also escapes angle brackets so the text can't imitate Claude Code's internal formatting. This sanitization requires Claude Code v2.1.228 or later.

#### How Claude Code handles the body of a synced skill

What Claude Code does with a synced skill's body depends on where the session runs:

* In a cloud session, [`!` commands](#inject-dynamic-context) can run under the usual [permission checks](#permission-checks-on-injected-commands).
* In a Cowork session on your desktop, the body keeps the behavior a local skill has, except that Claude Code replaces every `!` command line with the [`disableSkillShellExecution` placeholder](#inject-dynamic-context), as it does for every skill you supply there.
* In a terminal or VS Code session, [`!` commands](#inject-dynamic-context) can run under the usual [permission checks](#permission-checks-on-injected-commands). To stop them, turn on the [`disableSkillShellExecution`](/docs/en/settings-reference#disableskillshellexecution) setting, which also stops `!` commands in your own skills and in plugins.

In a terminal or VS Code session, a synced skill's `!` lines, `@` file references, and `${CLAUDE_PROJECT_DIR}` and `${CLAUDE_SESSION_ID}` placeholders can also reach Claude as literal text.

### Skills from MCP servers

[MCP servers can provide skills](/docs/en/mcp#use-skills-from-mcp-servers). Using them requires Claude Code v2.1.331 or later. Skills from [claude.ai connectors](/docs/en/mcp#use-mcp-servers-from-claude-ai) require v2.1.347 or later. Claude reads a skill's supporting files from the server as [MCP resources](/docs/en/mcp#use-mcp-resources). For prompts and rules, see [Approvals for MCP skills](/docs/en/mcp#approvals-for-mcp-skills).

#### Features Claude Code ignores in MCP skills

Because the server supplies the content, you can't use these features of [local skills](#where-skills-live) in an MCP skill:

* **Frontmatter fields**: `allowed-tools`, `disallowed-tools`, `hooks`, `model`, `effort`, `context`, `agent`, `background`, `shell`, `paths`, and `metadata`
* [`!` commands](#inject-dynamic-context)
* `@` file references
* `${CLAUDE_PROJECT_DIR}` and `${CLAUDE_SESSION_ID}` substitution

### Edit a skill during a session

Claude Code watches skill directories for file changes, except in [bare mode](/docs/en/headless#start-faster-with-bare-mode). When you add, edit, or remove a skill under `~/.claude/skills/`, the project `.claude/skills/`, or a `.claude/skills/` inside an `--add-dir` directory, Claude Code picks up the change within the current session.

If a new skill doesn't appear, run [`/reload-skills`](/docs/en/commands#all-commands).

> [!NOTE]
>
> Live change detection covers `SKILL.md` text. For a skill folder that is also a [plugin](/docs/en/plugins/loading#plugins-shared-through-a-repository), changes to `.mcp.json`, `agents/`, and `output-styles/` need `/reload-plugins` to take effect. Changes to `hooks/` need it too, except a [mod](/docs/en/plugins/mods/overview)'s module file when it [reloads on its own](/docs/en/env-vars).

### Remove a skill

How you remove a skill depends on where it came from:

* **Personal or project skill**: delete the skill's directory, `~/.claude/skills/<skill-name>/` or `.claude/skills/<skill-name>/`. Claude Code [drops it from `/skills` in the current session](#live-change-detection); content Claude Code already loaded from it follows the [skill content lifecycle](#skill-content-lifecycle).
* **Enterprise skill**: an administrator deletes the skill's directory from `.claude/skills/` inside the [managed settings directory](/docs/en/managed-settings#delivery-mechanisms), for example `/etc/claude-code/.claude/skills/<skill-name>/` on Linux.
* **Plugin skill**: disable or uninstall the plugin that provides it, from the `/plugin` menu or with `/plugin uninstall <plugin-name>@<marketplace-name>`. Claude Code unloads the plugin's skills when [the change applies](/docs/en/plugins/cli-reference#reload-plugins) or when you restart.
* **Skill synced from claude.ai**: turn the skill off for your claude.ai account, in the same place you [enabled it](#skills-in-cowork-and-cloud-sessions). In your terminal, restart Claude Code and run `/skills` to check that the skill is gone. If the skill is still listed, wait 10 minutes and restart again. If you delete the skill's files manually instead, the next sync downloads them again while the skill stays enabled on claude.ai.
* **Bundled skill**: set [`disableBundledSkills`](#bundled-skills) to `true` to turn off bundled skills, or set one skill to `"off"` in [`skillOverrides`](#override-skill-visibility-from-settings) to hide it.

To keep a personal or project skill but stop Claude from invoking it on its own, set [`disable-model-invocation: true`](#control-who-invokes-a-skill) in its frontmatter, or `"user-invocable-only"` in [`skillOverrides`](#override-skill-visibility-from-settings) when you don't want to edit the file.

## Configure skills

Skills are configured through YAML frontmatter at the top of `SKILL.md` and the markdown content that follows.

### Types of skill content

Skill files can contain any instructions, but thinking about how you want to invoke them helps guide what to include:

**Reference content** adds knowledge Claude applies to your current work. Conventions, patterns, style guides, domain knowledge. This content runs inline so Claude can use it alongside your conversation context.

```yaml theme={null}
---
name: api-conventions
description: API design patterns for this codebase
---

When writing API endpoints:
- Use RESTful naming conventions
- Return consistent error formats
- Include request validation
```

**Task content** gives Claude step-by-step instructions for a specific action, like deployments, commits, or code generation. These are often actions you want to invoke directly with `/skill-name` rather than letting Claude decide when to run them. Add `disable-model-invocation: true` to prevent Claude from triggering it automatically. The example below adds `context: fork`, which runs the skill in its own subagent context; see [Run skills in a subagent](#run-skills-in-a-subagent).

```yaml theme={null}
---
name: deploy
description: Deploy the application to production
context: fork
disable-model-invocation: true
---

Deploy the application:
1. Run the test suite
2. Build the application
3. Push to the deployment target
```

Keep the body itself concise. Once a skill loads, its content [stays in context across turns](#skill-content-lifecycle), so every line is a recurring token cost. State what to do rather than narrating how or why, and apply the same conciseness test you would for [CLAUDE.md content](/docs/en/best-practices#keep-claude-md-short).

### Frontmatter reference

Configure a skill with YAML [frontmatter](/docs/en/glossary#frontmatter) between `---` markers at the top of `SKILL.md`, and write the skill's instructions as Markdown after the closing `---`. Field names use lowercase words separated by hyphens, except `when_to_use`. A [command file](#where-skills-live) in `.claude/commands/` accepts the same fields except `name` and `paths`. This example sets four fields:

```yaml theme={null}
---
name: my-skill
description: What this skill does
disable-model-invocation: true
allowed-tools: Read Grep
---

Your skill instructions here...
```

All fields are optional. Only `description` is recommended so Claude knows when to use the skill. A field name must match the table exactly, hyphens included: Claude Code ignores a field it doesn't recognize without reporting an error. Boolean fields accept `yes`, `no`, `on`, `off`, `1`, and `0` in any letter case, in addition to `true` and `false`.

Put the opening `---` on the file's first line. Otherwise Claude Code treats the whole file, `---` markers included, as skill content. If the YAML between the markers is invalid, the skill can still load without limits such as `disable-model-invocation`. See [Skill not triggering](#skill-not-triggering).

| Field | Required | Description |
| :- | :- | :- |
| `name` | No | Command name shown in the `/` menu. Defaults to the directory name. See [How a skill gets its command name](#how-a-skill-gets-its-command-name) for how the field interacts with the name you type to invoke the skill. |
| `description` | Recommended | What the skill does and when to use it. Claude uses this to decide when to apply the skill. If omitted, uses the first non-empty line of the markdown content. Put the key use case first: the combined `description` and `when_to_use` text is truncated at 1,536 characters in the skill listing to reduce context usage. Angle brackets in the text [show as `&lt;` and `&gt;`](#angle-brackets-in-a-skill-description). |
| `when_to_use` | No | Additional context for when Claude should invoke the skill, such as trigger phrases or example requests. Appended to `description` in the skill listing and counts toward the 1,536-character cap. |
| `argument-hint` | No | Hint shown during autocomplete to indicate expected arguments. Example: `[issue-number]` or `[filename] [format]`. |
| `arguments` | No | Named positional arguments for [`$name` substitution](#available-string-substitutions) in the skill content. Accepts a space-separated string or a YAML list. Names map to argument positions in order. |
| `disable-model-invocation` | No | Set to `true` to prevent Claude from automatically loading this skill. Use for workflows you want to trigger manually with `/name`. Also prevents the skill from being [preloaded into subagents](/docs/en/sub-agents#preload-skills-into-subagents) and from running when a [session-scoped scheduled task](/docs/en/scheduled-tasks) fires with the skill as its prompt. Default: `false`. |
| `user-invocable` | No | Set to `false` when only Claude should invoke the skill: Claude Code hides it from the `/` menu and doesn't run it when you type `/name`. Use for background knowledge users shouldn't invoke directly. Default: `true`. |
| `allowed-tools` | No | Tools Claude can temporarily use without asking permission once this skill is invoked. Accepts a space- or comma-separated string, or a YAML list. See [Pre-approve tools for a skill](#pre-approve-tools-for-a-skill). |
| `disallowed-tools` | No | Tools whose calls Claude Code denies while this skill is active, such as the `AskUserQuestion` tool for a background loop. Accepts a space- or comma-separated string, or a YAML list. Without `context: fork`, the restriction applies to calls Claude makes after you or Claude invoke the skill, for the rest of that [turn](/docs/en/glossary#turn). Like deny rules, the field can't block the [`EndConversation`](/docs/en/tools-reference#endconversation-tool-behavior) tool while any other tool remains. |
| `model` | No | Model for the turn when you [run this skill with `/name`](#where-you-write-the-skills-name). Accepts [`/model`](/docs/en/model-config) values, or `inherit` for the active model. When Claude runs the skill, the session keeps its model. The same can happen in plan mode, in [auto mode](/docs/en/permission-modes#eliminate-prompts-with-auto-mode), or under [model restrictions](/docs/en/model-config#restrict-model-selection). With `context: fork`, the value is the forked subagent's [per-invocation model](/docs/en/sub-agents#choose-a-model). |
| `effort` | No | [Effort level](/docs/en/model-config#adjust-effort-level) for the rest of the current turn. Overrides the session effort level, but not the [`CLAUDE_CODE_EFFORT_LEVEL`](/docs/en/env-vars#variables) environment variable. With `context: fork`, the value sets the forked subagent's effort level instead. For a fork on another model, see [Effort level of subagents and teammates](/docs/en/model-config#effort-level-of-subagents-and-teammates). Options: `low`, `medium`, `high`, `xhigh`, `max`; available levels depend on the model. |
| `context` | No | Set to `fork` to run in a forked subagent context. See [Run skills in a subagent](#run-skills-in-a-subagent). |
| `agent` | No | Which subagent type to use when `context: fork` is set. |
| `background` | No | Only applies with `context: fork`. Set to `false` to wait for the forked subagent's result in the turn that invoked the skill, instead of [running it in the background](#run-skills-in-a-subagent). Default: `true`. |
| `hooks` | No | Hook definitions as a YAML map keyed by event name, such as `PreToolUse`. See [Hooks in skills and agents](/docs/en/hooks#hooks-in-skills-and-agents) for the configuration format, the `once` option, and the [limits on skill hooks](/docs/en/hooks#limits-on-skill-hooks). |
| `paths` | No | Glob patterns for the files that activate this skill, as a comma-separated string or a YAML list. Write them in the same format as [path-specific rules](/docs/en/memory#path-specific-rules), relative to your [primary working directory](/docs/en/permissions#working-directories). [Some cases](#skill-paths-dont-match) use Claude's current directory instead. |
| `shell` | No | Shell to use for `` !`command` `` and ` ```! ` blocks in this skill. Accepts `bash` or `powershell`. Defaults to `bash`, or to `powershell` on Windows without Git Bash. Setting `powershell` runs these commands via PowerShell when the [PowerShell tool](/docs/en/tools-reference#powershell-tool) is enabled. See [How injected commands run](#how-injected-commands-run). |
| `metadata` | No | Free-form YAML map for your own key-value data, such as entitlement or catalog fields, read by your own tooling from `SKILL.md`. Claude Code doesn't act on its contents, and drops a value that isn't a map. Don't reuse frontmatter field names such as `paths` as keys. |
| `license` | No | License covering the skill. Part of the [Agent Skills](https://agentskills.io) spec; see [Using skill frontmatter outside Claude Code](#using-skill-frontmatter-outside-claude-code). Claude Code accepts the field but doesn't act on it. |
| `compatibility` | No | Environment requirements for the skill, such as intended products or system prerequisites, as defined by the [Agent Skills](https://agentskills.io) spec; see [Using skill frontmatter outside Claude Code](#using-skill-frontmatter-outside-claude-code). Accepts a string of up to 500 characters. Claude Code accepts the field but doesn't act on it. |

#### Using skill frontmatter outside Claude Code

Claude Code accepts every field in the table above. Outside Claude Code, you can use only the fields in the [Agent Skills](https://agentskills.io) spec:

| Distribution path | Frontmatter fields you can use |
| :- | :- |
| Claude Code skills at [any level](#where-skills-live), including [plugin](/docs/en/plugins/overview) skills | Every field in the table above |
| claude.ai skill uploads, the Skills API, and packaging with `package_skill.py` from [anthropics/skills](https://github.com/anthropics/skills) | `name`, `description`, `license`, `compatibility`, `metadata`, `allowed-tools` |

When you enable a personal skill for your claude.ai account, for example to use it in [Cowork and cloud sessions](#skills-in-cowork-and-cloud-sessions) and scheduled tasks, you upload it to claude.ai. The same rules apply to that upload.

If you include any field the spec doesn't allow, packaging or upload fails with a hard error instead of ignoring the field:

```
Unexpected key(s) in SKILL.md frontmatter: argument-hint. Allowed properties are: allowed-tools, compatibility, description, license, metadata, name
```

Restricting frontmatter to the spec's six fields avoids the unexpected-key error above. The [Agent Skills spec](https://agentskills.io) and the [Skills API requirements](https://docs.claude.com/en/api/skills-guide) define everything else those paths validate. Claude Code-only body features, such as [dynamic context injection](#inject-dynamic-context), don't function in claude.ai chat or through the API. Claude Code accepts all six fields, so frontmatter that follows the spec loads in Claude Code without changes.

#### How a skill gets its command name

The command you type to invoke a skill comes from where the skill file lives and, for skill directories and plugin skills, from the frontmatter `name` field. In a personal or project skill directory, `name` sets the command that the `/` menu shows and that you type, unless another command already uses that name. The directory name also invokes the skill. In a plugin skill, `name` sets the last segment of the command and the plugin prefix stays in place.

The table below shows where the command name comes from for each layout:

| Skill location | Command name source | Example |
| :- | :- | :- |
| Skill directory under `~/.claude/skills/` or `.claude/skills/` | Frontmatter `name` or the directory name | `.claude/skills/deploy-staging/SKILL.md` → `/deploy-staging`, or `/deploy` with `name: deploy` |
| [Nested](#where-skills-live) `.claude/skills/` directory, when the directory name clashes with another skill | Subdirectory path relative to the working directory, then the skill directory name | `apps/web/.claude/skills/deploy/SKILL.md` → `/apps/web:deploy` |
| `.claude/skills/` in an [added directory outside the project](#skills-from-additional-directories), when the skill directory name clashes with an enterprise, personal, or project skill, or one in a directory added earlier | The added directory's folder name, then the skill directory name. When two added directories share a folder name, the prefix starts with the parent folder's name. Requires v2.1.309 or later | `../cli/.claude/skills/verify/SKILL.md` with `--add-dir ../cli` → `/cli:verify`. With `--add-dir ../a/cli --add-dir ../b/cli`, a `verify` skill in each, and none elsewhere, the one in `../a/cli` → `/verify` and the other → `/b/cli:verify` |
| File under `.claude/commands/` | File name without extension | `.claude/commands/deploy.md` → `/deploy` |
| File in a subdirectory of `.claude/commands/` | Subdirectory path relative to `commands/` with each `/` replaced by `:`, then the file name without extension | `.claude/commands/frontend/component.md` → `/frontend:component` |
| Plugin `skills/` subdirectory | Frontmatter `name` or the directory name, namespaced by plugin | `my-plugin/skills/review/SKILL.md` → `/my-plugin:review`, or `/my-plugin:fancy` with `name: fancy` |
| Plugin root `SKILL.md` | Frontmatter `name`, with the plugin directory name as a fallback | `my-plugin/SKILL.md` with `name: review` → `/my-plugin:review`. See [a single skill at the plugin root](/docs/en/plugins/components#skills) |
| Skill [synced from claude.ai](#how-synced-skills-behave) | The skill's name on your claude.ai account | Account skill `deploy` → `/deploy` while [no other command uses that name](#when-a-synced-skill-name-matches-another-command) |

In a plugin skill, the frontmatter `name` replaces the directory name in the last segment of the command, so `my-plugin/skills/review/SKILL.md` with `name: fancy` becomes `/my-plugin:fancy`. The bare `/fancy` also invokes the skill unless another command already uses that name. If the `name` you write already starts with the plugin's own prefix, Claude Code doesn't add the prefix again on v2.1.246 or later. For example, `name: my-plugin:fancy` still becomes `/my-plugin:fancy`. From v2.1.216 through v2.1.245, Claude Code doubled the prefix when the `name` already carried it.

In [non-interactive sessions](/docs/en/headless), the names `help` and `feedback` aren't reserved for their terminal-only built-in commands, so a plugin skill with one of those names keeps its bare command there. Every other terminal-only built-in's name, such as `/login`, stays reserved even though the command can't run in those sessions.

For a plugin-root `SKILL.md`, there is no skill directory to take the name from, so `name` supplies the whole final segment. Without a `name` field, Claude Code falls back to the plugin's directory name.

#### Characters a skill name can't hold

If a skill or custom command is missing from the `/` menu, or the menu doesn't show a skill's frontmatter `name`, check the name. Claude Code refuses a command name or a frontmatter `name` that contains characters such as these:

* A zero-width space or a control character
* A private-use or unassigned character, such as a glyph from an icon font
* A character that changes the direction of the text around it
* A blank other than one plain space between words, such as a no-break space, two spaces in a row, or a space at the start or end
* `<` or `>`

A custom command or skill doesn't load when Claude Code refuses its directory or file name. Rename that folder or file to remove the characters. A skill still loads when these characters are only in a plugin skill folder's name or in its frontmatter `name`:

* **Folder in a plugin's `skills/` directory or its manifest's [`skills` paths](/docs/en/plugins/components#skills)**: these characters become hyphens in the skill's command name, so type the command with the hyphens.
* **Frontmatter `name`**: the `/` menu doesn't show the `name` value and typing it doesn't invoke the skill. Edit the `name:` line to remove the characters.

To find out which name Claude Code refused, start it with [`claude --debug`](/docs/en/cli-reference#cli-flags) from your shell and search the [debug log](/docs/en/debug-your-config) for `[names]`. In an interactive session, a [startup notice](/docs/en/errors#skill-or-command-name-refused) also tells you that names were refused. After a rename or a `name:` edit, restart the session, unless the file is in a directory Claude Code [watches for changes](#live-change-detection).

#### Available string substitutions

Skills support string substitution for dynamic values in the skill content:

| Variable | Description |
| :- | :- |
| `$ARGUMENTS` | All arguments passed when invoking the skill. When no placeholder receives an argument, Claude Code appends them as `ARGUMENTS: <value>`. See [Pass arguments to skills](#pass-arguments-to-skills). |
| `$ARGUMENTS[N]` | Access a specific argument by 0-based index, such as `$ARGUMENTS[0]` for the first argument. |
| `$N` | Shorthand for `$ARGUMENTS[N]`, such as `$0` for the first argument or `$1` for the second. |
| `$name` | Named argument declared in the [`arguments`](#frontmatter-reference) frontmatter list. Names map to positions in order, so with `arguments: [issue, branch]` the placeholder `$issue` expands to the first argument and `$branch` to the second. |
| `${CLAUDE_SESSION_ID}` | The current session ID. Useful for logging, creating session-specific files, or correlating skill output with sessions. |
| `${CLAUDE_EFFORT}` | The current effort level: `low`, `medium`, `high`, `xhigh`, or `max`. Use this to adapt skill instructions to the active effort setting. |
| `${CLAUDE_SKILL_DIR}` | The directory containing the skill's `SKILL.md` file. For plugin skills, this is the skill's subdirectory within the plugin, not the plugin root. Use this in bash injection commands to reference scripts or files bundled with the skill, regardless of the current working directory. |
| `${CLAUDE_PROJECT_DIR}` | Usually the directory the session started in. Use this to reference project-local scripts or files, such as `${CLAUDE_PROJECT_DIR}/.claude/hooks/helper.sh`, independent of where the skill is installed. |
| `${CLAUDE_PLUGIN_ROOT}` | The plugin's installation directory. Substituted only in plugin skills. Use this to reference scripts or files bundled anywhere in the plugin, including resources shared between the plugin's skills. See [plugin environment variables](/docs/en/plugins/manifest-reference#environment-variables). |
| `${CLAUDE_PLUGIN_DATA}` | The plugin's [persistent data directory](/docs/en/plugins/components#path-variables-and-persistent-data), which survives plugin updates. Substituted only in plugin skills. Use this to reference installed dependencies, generated files, or caches that must outlive an update. |

Claude Code substitutes `${CLAUDE_SKILL_DIR}` and `${CLAUDE_PROJECT_DIR}` in two places: the skill's markdown content, and Bash rules in the [`allowed-tools`](#frontmatter-reference) frontmatter. In a plugin skill, Claude Code substitutes `${CLAUDE_PLUGIN_ROOT}` and `${CLAUDE_PLUGIN_DATA}` in the same two places. Using the same variable in both places lets a skill run a bundled script without a permission prompt. The following skill shows the pattern:

```yaml theme={null}
---
name: render-chart
description: Render a chart from a CSV file
allowed-tools: Bash("${CLAUDE_SKILL_DIR}/scripts/render.sh" *)
---

Run `"${CLAUDE_SKILL_DIR}/scripts/render.sh" <csv-file>` to render the chart.
```

If you install this skill at `~/.claude/skills/render-chart/`, both occurrences of `${CLAUDE_SKILL_DIR}` expand to that directory. The `allowed-tools` rule then matches the exact command the skill body tells Claude to run.

Indexed arguments use shell-style quoting, so wrap multi-word values in quotes to pass them as a single argument. For example, `/my-skill "hello world" second` makes `$0` expand to `hello world` and `$1` to `second`. The `$ARGUMENTS` placeholder always expands to the full argument string as typed.

An indexed placeholder with no corresponding argument, such as `$2` when only one argument was passed, stays in the content unchanged. A named placeholder from the [`arguments`](#frontmatter-reference) frontmatter with no matching argument expands to an empty string.

If you pass an argument value that itself contains text such as `$1` or `$ARGUMENTS`, Claude Code inserts it as literal text and doesn't expand it. For example, if a skill's body contains `Summarize $0` and you run `/summarize "$ARGUMENTS from yesterday"`, Claude receives `Summarize $ARGUMENTS from yesterday`. Claude Code still replaces `${CLAUDE_*}` variables such as `${CLAUDE_SKILL_DIR}` after it inserts the arguments.

To include a literal `$` before a digit, `ARGUMENTS`, or a declared argument name, such as `$1.00` in prose, escape it with a backslash: `\$1.00`. A backslash before any other `$` is left unchanged. Only a single backslash directly before the token escapes it. A doubled backslash such as `\\$1` leaves both backslashes in place, and `$1` still expands to the argument value. The backslash escape covers only these argument placeholders. A backslash doesn't prevent substitution of a `${CLAUDE_*}` variable where the variable applies.

**Example using substitutions:**

```yaml theme={null}
---
name: session-logger
description: Log activity for this session
---

Log the following to logs/${CLAUDE_SESSION_ID}.log:

$ARGUMENTS
```

### Add supporting files

Skills can include multiple files in their directory. This keeps `SKILL.md` focused on the essentials while letting Claude access detailed reference material only when needed. Large reference docs, API specifications, or example collections don't need to load into context every time the skill runs.

```text theme={null}
my-skill/
├── SKILL.md (required - overview and navigation)
├── reference.md (detailed API docs - loaded when needed)
├── examples.md (usage examples - loaded when needed)
└── scripts/
    └── helper.py (utility script - executed, not loaded)
```

Reference supporting files from `SKILL.md` so Claude knows what each file contains and when to load it:

```markdown theme={null}
## Additional resources

- For complete API details, see [reference.md](reference.md)
- For usage examples, see [examples.md](examples.md)
```

> [!TIP]
>
> Keep `SKILL.md` under 500 lines. Move detailed reference material to separate files.

### Control who invokes a skill

By default, both you and Claude can invoke any skill. You can type `/skill-name` to invoke it directly, and Claude can load it automatically when relevant to your conversation. Two frontmatter fields let you restrict this:

* **`disable-model-invocation: true`**: Claude can't invoke the skill on its own. Use this for workflows with side effects or that you want to control timing, like `/commit`, `/deploy`, or `/send-slack-message`. You don't want Claude deciding to deploy because your code looks ready.

* **`user-invocable: false`**: Only Claude can invoke the skill. Use this for background knowledge that isn't actionable as a command. A `legacy-system-context` skill explains how an old system works. Claude should know this when relevant, but `/legacy-system-context` isn't a meaningful action for users to take.

This example creates a deploy skill. If you set `disable-model-invocation: true`, Claude can't run the skill automatically:

```yaml theme={null}
---
name: deploy
description: Deploy the application to production
disable-model-invocation: true
---

Deploy $ARGUMENTS to production:

1. Run the test suite
2. Build the application
3. Push to the deployment target
4. Verify the deployment succeeded
```

If Claude tries when your message doesn't include `/deploy` as a [separate word with no punctuation attached](#where-you-write-the-skills-name), Claude Code blocks the call. To deploy, run `/deploy` yourself.

Here's how the two fields affect invocation and context loading:

| Frontmatter | You can invoke | Claude can invoke | When loaded into context |
| :- | :- | :- | :- |
| (default) | Yes | Yes | Description in context, full skill loads when invoked |
| `disable-model-invocation: true` | Yes | Not on its own | Description not in context, full skill loads when invoked |
| `user-invocable: false` | No | Yes | Description in context, full skill loads when invoked |

> [!NOTE]
>
> In a regular session, skill descriptions are loaded into context so Claude knows what's available, but full skill content only loads when invoked. [Subagents with preloaded skills](/docs/en/sub-agents#preload-skills-into-subagents) work differently: the full skill content is injected at startup.

#### Where you write the skill's name

To run a skill directly, put its name at the start of your message. After plain text, the name gives Claude permission to run the skill but doesn't run it:

| Where | Example | What happens |
| :- | :- | :- |
| At the start of your message | `/deploy staging` | Claude Code runs the skill directly |
| After plain text, as a separate word with no punctuation attached | `go ahead and /deploy to staging` | Nothing runs directly. The name counts as your permission for that message: Claude can run the skill while it responds, and judges from your wording whether you asked it to |

To write about the skill without permitting a run, leave off the slash.

### Skill content lifecycle

When you or Claude invoke a skill, the rendered `SKILL.md` content enters the conversation as a single message and stays there across later turns. This persistence applies to the skill's instructions, not to its [`allowed-tools`](#pre-approve-tools-for-a-skill) grant. Claude Code does not re-read the skill file on later turns, so write guidance that should apply throughout a task as standing instructions rather than one-time steps.

When Claude re-invokes a skill whose rendered content is identical to the copy already in context, Claude Code adds a short note that the skill is already loaded rather than a second copy of the content. When the rendered content differs, because the arguments changed or a [dynamic context](#inject-dynamic-context) command produced new output, Claude Code appends the full content again.

[Auto-compaction](/docs/en/how-claude-code-works#when-context-fills-up) carries invoked skills forward within a token budget. When the conversation is summarized to free context, Claude Code re-attaches the most recent invocation of each skill after the summary, keeping the first 5,000 tokens of each. Re-attached skills share a combined budget of 25,000 tokens. Claude Code fills this budget starting from the most recently invoked skill, so older skills can be dropped entirely after compaction if you have invoked many in one session.

If Claude stops following a skill partway through a session, see [Claude stops following a skill](#claude-stops-following-a-skill).

### Pre-approve tools for a skill

When you or Claude invoke a skill, its `allowed-tools` field lets Claude use the listed tools without prompting you for approval. The grant has limits such as these:

* **Duration**: in the main conversation, the grant clears when you send a message after the turn that invokes the skill ends. To pre-approve tools for the whole session, add allow rules to your [permission settings](/docs/en/permissions) instead.
* **Unlisted tools**: Claude can still call tools that aren't listed, under your permission settings.
* **[Auto mode](/docs/en/permission-modes#eliminate-prompts-with-auto-mode)**: the classifier can block a Bash or PowerShell command listed in `allowed-tools`.

Claude Code applies a project skill's `allowed-tools` even in a `-p` run in a folder you've never trusted. A skill can grant itself broad tool access, so review the `allowed-tools` of skills checked into a repository before you run Claude Code there. To withhold the field from repository skills across your organization, see [When only managed permission rules apply](#when-only-managed-permission-rules-apply).

This skill lets Claude run git commands without per-use approval whenever you invoke it:

```yaml theme={null}
---
name: commit
description: Stage and commit the current changes
disable-model-invocation: true
allowed-tools: Bash(git add *) Bash(git commit *) Bash(git status *)
---
```

To block tools while a skill is active, list them in the skill's `disallowed-tools` field. Without `context: fork`, the restriction applies to calls Claude makes after you or Claude invoke the skill, for the rest of that turn. With `context: fork`, it applies to the forked subagent's calls.

To block tools across all skills and prompts, add deny rules in your [permission settings](/docs/en/permissions).

#### When managed settings lock hooks to plugins

When your organization's managed settings list `hooks` in `strictPluginOnlyCustomization`, a personal or project skill whose frontmatter declares `hooks` loses its `allowed-tools` pre-approval, apart from the [skills that keep it](/docs/en/settings-reference#strictpluginonlycustomization-hooks).

* **Check**: type `/status` in a Claude Code session. If `/status` shows [`Enterprise managed settings`](/docs/en/settings#check-what-your-organization-enforces), ask your administrator whether `strictPluginOnlyCustomization` lists `hooks`.
* **Fix**: remove `hooks` from the skill's frontmatter, because its hooks don't run under that setting. To keep them, [move the skill into a plugin](/docs/en/hooks#limits-on-skill-hooks) that you install from a marketplace.

#### When only managed permission rules apply

When your organization sets `allowManagedPermissionRulesOnly` in managed settings, Claude Code ignores `allowed-tools` in project and personal skills and in the [other sources the setting's entry lists](/docs/en/settings-reference#allowmanagedpermissionrulesonly). For project and personal skills, this requires Claude Code v2.1.282 or later.

The tools an affected skill lists go through your organization's managed rules and the normal permission prompt instead. Run `/status` to list each skill whose `allowed-tools` Claude Code has ignored so far in the session. An injected command in the skill that no managed rule allows follows [Permission checks on injected commands](#permission-checks-on-injected-commands).

### Pass arguments to skills

Both you and Claude can pass arguments when invoking a skill. Arguments are available via the `$ARGUMENTS` placeholder.

This skill fixes a GitHub issue by number. The `$ARGUMENTS` placeholder gets replaced with whatever follows the skill name:

```yaml theme={null}
---
name: fix-issue
description: Fix a GitHub issue
disable-model-invocation: true
---

Fix GitHub issue $ARGUMENTS following our coding standards.

1. Read the issue description
2. Understand the requirements
3. Implement the fix
4. Write tests
5. Create a commit
```

When you run `/fix-issue 123`, Claude receives `Fix GitHub issue 123 following our coding standards...`

If you invoke a skill with arguments but no placeholder in the skill's content receives one, Claude Code appends `ARGUMENTS: <your input>` to the end of the skill content. A placeholder is `$ARGUMENTS`, an indexed form such as `$1`, or a named argument.

With no argument at its position, a placeholder counts as receiving one only if it's named:

* **Indexed placeholder, such as `$1`**: stays as literal text
* **Named placeholder, such as `$issue`**: expands to an empty string

To access individual arguments by position, use `$ARGUMENTS[N]` or the shorter `$N`:

```yaml theme={null}
---
name: migrate-component
description: Migrate a component from one language to another
---

Migrate the $ARGUMENTS[0] component from $ARGUMENTS[1] to $ARGUMENTS[2].
Preserve all existing behavior and tests.
```

Running `/migrate-component SearchBar JavaScript TypeScript` replaces `$ARGUMENTS[0]` with `SearchBar`, `$ARGUMENTS[1]` with `JavaScript`, and `$ARGUMENTS[2]` with `TypeScript`. The same skill using the `$N` shorthand:

```yaml theme={null}
---
name: migrate-component
description: Migrate a component from one language to another
---

Migrate the $0 component from $1 to $2.
Preserve all existing behavior and tests.
```

#### Stack several skills in one message

When you type at the Claude Code prompt in your terminal, you can stack several skills at the start of one message. Through the Agent SDK or `claude -p`, Claude Code loads only the first skill, with the rest of the line as its arguments. At the terminal prompt, typing `/write-tests /fix-issue 123` loads both skills and passes the trailing text `123` as `$ARGUMENTS` to each of them.

Claude Code expands the first skill plus up to five more stacked after it. Expansion stops at the first token that isn't an inline user-invocable skill. If you stack a skill that runs as a [forked subagent](#run-skills-in-a-subagent), such as [`/code-review`](/docs/en/code-review-local), or one whose arguments may start with another command, such as `/loop`, expansion ends there. That token and everything after it become the argument text for every expanded skill.

## Advanced patterns

### Inject dynamic context

The `` !`<command>` `` syntax runs shell commands before the skill content is sent to Claude. The command output replaces the placeholder, so Claude receives actual data, not the command itself. For a skill synced from your claude.ai account, see [How Claude Code handles the body of a synced skill](#how-claude-code-handles-the-body-of-a-synced-skill).

This skill summarizes a pull request by fetching live PR data with the GitHub CLI. The `` !`gh pr diff` `` and other commands run first, and their output gets inserted into the prompt:

```yaml theme={null}
---
name: pr-summary
description: Summarize changes in a pull request
context: fork
agent: Explore
allowed-tools: Bash(gh *)
---

## Pull request context
- PR diff: !`gh pr diff`
- PR comments: !`gh pr view --comments`
- Changed files: !`gh pr diff --name-only`

## Your task
Summarize this pull request...
```

Substitution runs once over the original file. Command output is inserted as plain text and is not re-scanned for further `` !`<command>` `` placeholders, so a command cannot emit a placeholder for a later pass to expand.

The inline form is only recognized when `!` appears at the start of a line or immediately after whitespace. If `!` follows another character, as in `` KEY=!`cmd` ``, the placeholder is left as literal text and the command does not run.

For multi-line commands, use a fenced code block opened with ` ```! ` instead of the inline form:

````markdown theme={null}
## Environment
```!
node --version
git status --short
```
````

To disable this behavior for skills and custom commands from user, project, plugin, synced, or [additional-directory](#skills-from-additional-directories) sources, set `"disableSkillShellExecution": true` in [settings](/docs/en/settings). Each command is replaced with `[shell command execution disabled by policy]` instead of being run. Bundled and managed skills are not affected. This setting is most useful in [managed settings](/docs/en/managed-settings), where users cannot override it.

> [!TIP]
>
> To request deeper reasoning when a skill runs, include `ultrathink` anywhere in the skill content. See [Use ultrathink for one-off deep reasoning](/docs/en/model-config#use-ultrathink-for-one-off-deep-reasoning).

#### How injected commands run

Claude Code picks the tool that runs a skill's injected commands from the `shell` key in the skill's frontmatter and your environment. Every combination runs the commands through the Bash tool or the PowerShell tool, except one that fails the invocation outright:

* `shell: powershell`, with the [PowerShell tool](/docs/en/tools-reference#powershell-tool) enabled: the commands run through the PowerShell tool.
* `shell: bash` when bash isn't available: the invocation fails before any command runs. This happens on Windows without Git Bash. Claude Code shows ``Skill <name> requires bash (`shell: bash` in frontmatter) but Git Bash was not found``.
* Any other combination: the commands run through the Bash tool when bash is available. When it isn't, they run through the PowerShell tool.

Either tool runs the commands the same way it runs Claude's own shell commands. They share the working directory, timeout, and output handling:

* **Working directory**: Claude Code runs each command in the session shell's current working directory. That directory moves when Claude runs `cd`. Use [`${CLAUDE_SKILL_DIR}` or `${CLAUDE_PROJECT_DIR}`](#available-string-substitutions) in paths that must resolve the same way every time.
* **stderr**: with the default `bash` shell, Claude Code merges stderr into stdout. Anything the command writes to stderr appears in the injected text.
* **Timeout**: each command runs under the Bash tool's default 2-minute [timeout](/docs/en/tools-reference#timeout-and-output-limits). When the Bash tool [moves a timed-out command to the background](/docs/en/tools-reference#foreground-commands-that-move-to-the-background), the skill still renders. The injected text reports the move and names the background task and the file collecting the command's output. When the command is one the Bash tool never auto-backgrounds, Claude Code kills it at the timeout. That failure [aborts the invocation](#when-an-injected-command-fails).
* **Output size**: output past the Bash tool's inline ceiling arrives as a file path plus a short preview, not truncated text. [Output limits](/docs/en/tools-reference#output-limits) covers the ceiling and how to adjust each boundary.

The PowerShell tool applies the same timeout, backgrounding, and output-ceiling behavior to the commands it runs. See the [PowerShell tool](/docs/en/tools-reference#powershell-tool) section for its specifics.

#### When an injected command fails

A failed command aborts the entire skill invocation, not just its own placeholder. Claude never sees the skill content for that invocation. The abort shows `Shell command failed for pattern "..."`. The error message includes the command's output.

With the default `bash` shell, any non-zero exit code counts as a failure. One carveout applies: Claude Code treats exit code 1 from [search and comparison commands](/docs/en/tools-reference#output-limits) as a normal result and injects their output. Exit codes of 2 or higher fail even for those commands.

Which commands get the carveout depends on the shell:

* Default `bash` shell: the commands listed under [Output limits](/docs/en/tools-reference#output-limits)
* `shell: powershell`, when the PowerShell tool is enabled: a [different set](/docs/en/tools-reference#exit-code-1-from-searches-and-git-diff-in-powershell) that includes `grep` and `git diff` but not `find` or `diff`

With the default `bash` shell, append `|| true` to any other command you expect to exit non-zero. A check script that exits 1 when it finds problems is one example.

#### When no shell command was run

`No shell command in <name> was run` means one of its shell commands contains a character the tool doesn't accept. To find and remove the character, see the [error reference](/docs/en/errors#no-shell-command-was-run).

#### Permission checks on injected commands

Injected commands never prompt for permission while the skill renders. Claude Code checks each one against your [permission rules](/docs/en/permissions) first. A command a deny rule matches aborts the invocation with `Shell command permission check failed for pattern "..."`.

Outside [auto mode](/docs/en/permission-modes#eliminate-prompts-with-auto-mode), when a command's permission check returns anything other than allow, Claude Code aborts the invocation. To keep an unmatched command from aborting, pre-approve it with [`allowed-tools`](#pre-approve-tools-for-a-skill), within limits such as these:

* **Deny and ask rules**: a command that one of them matches still aborts. To find the rule, see [Manage permissions](/docs/en/permissions#manage-permissions).
* **Managed-only rules**: if `/status` in the session lists the skill under `allowed-tools ignored this session`, see [When only managed permission rules apply](#when-only-managed-permission-rules-apply).
* **Bare repository folders**: a folder looks bare when it holds a `HEAD` file directly beside `refs` or `commondir`. When the closest repository at or above the working directory looks bare, Claude Code ignores `allowed-tools` for a Bash command that contains `git` or that Claude Code can't parse. If you trust that folder, allow the command with [`/permissions`](/docs/en/permissions#manage-permissions) in the session.

In auto mode, a command that would otherwise need your approval doesn't abort the invocation. The skill loads with an instruction telling Claude to run the command first, and Claude's own call then goes through [auto mode's usual checks](/docs/en/permission-modes#how-the-classifier-evaluates-actions). The invocation still aborts in a [forked skill](#run-skills-in-a-subagent) that sets `agent`, and in a session where Claude doesn't have the [shell tool that runs injected commands](#how-injected-commands-run).

`PreToolUse` hooks don't fire for injected commands that run as the skill loads. To log or block the ones that pass the permission check, use a [`PreSkillShellCommand` hook](/docs/en/hooks#preskillshellcommand).

### Run skills in a subagent

Add `context: fork` to your frontmatter when you want a skill to run in isolation. Claude Code starts a new subagent of the type set in the `agent` field and gives it the skill content as its prompt. The subagent doesn't see your conversation history, so the skill's instructions have to stand on their own.

> [!NOTE]
>
> Despite the name, a skill with `context: fork` doesn't run in a [fork of the current conversation](/docs/en/sub-agents#fork-the-current-conversation), which would hand the subagent everything you've discussed so far. When the task depends on that history, fork the conversation instead of using `context: fork`.

The forked subagent can run in the [background](/docs/en/sub-agents#run-subagents-in-foreground-or-background): you keep working while it runs, and its result arrives in your conversation when it completes. Whether the subagent runs in the background depends on where you invoke the skill:

* **Interactive terminal session**: the subagent runs in the background by default
* **VS Code extension's chat panel or the Desktop app**: the subagent can run in the background or in the turn that invoked the skill

To make Claude Code wait for the result, set `background: false` in the frontmatter. Claude Code also waits in cases like these:

* With the `-p` flag or the Agent SDK
* When you set [`CLAUDE_CODE_DISABLE_BACKGROUND_TASKS`](/docs/en/env-vars) to `1`, which also turns off other background task features
* When you invoke a forked skill while an earlier invocation of the same skill is still running
* When a [session-scoped scheduled task](/docs/en/scheduled-tasks) fires with the skill as its prompt

When an agent in a [dynamic workflow](/docs/en/workflows) invokes a forked skill, that agent waits for and receives the result, even when the skill doesn't set `background: false`. Before v2.1.295, when the skill ran in the background, that agent didn't wait for it. The skill's result then arrived in your main conversation instead of reaching the agent.

A backgrounded fork also runs with the [narrower tool set that applies to background subagents](/docs/en/sub-agents#run-subagents-in-foreground-or-background): the skill's subagent is a regular agent type, so the exemption for subagents that fork the conversation doesn't cover it. If your skill's steps depend on a tool outside that set, set `background: false` to keep the full tool set.

A forked skill that runs in the background applies its edits outside your session's [checkpoints](/docs/en/checkpointing#subagent-edits-not-restored). After one, `/rewind` restores only the files Claude had already edited in your conversation. The skill's edits to other files stay, so use git to revert them.

> [!WARNING]
>
> `context: fork` only makes sense for skills with explicit instructions. If your skill contains guidelines like "use these API conventions" without a task, the subagent receives the guidelines but no actionable prompt, and returns without meaningful output.

Skills and [subagents](/docs/en/sub-agents) work together in two directions:

| Approach | System prompt | Task | Also loads |
| :- | :- | :- | :- |
| Skill with `context: fork` | From agent type | SKILL.md content | CLAUDE.md, per the agent's [startup context](/docs/en/sub-agents#what-loads-at-startup) |
| Subagent with `skills` field | Subagent's markdown body | Claude's delegation message | Preloaded skills + CLAUDE.md, per the subagent's [startup context](/docs/en/sub-agents#what-loads-at-startup) |

With `context: fork`, you write the task in your skill and pick an agent type to execute it. The built-in Explore and Plan agents [start without CLAUDE.md and git status](/docs/en/sub-agents#what-loads-at-startup) to keep their context small. Put everything the task needs in your SKILL.md. A forked skill using `agent: Explore` starts with that content and the agent's own system prompt, and none of your CLAUDE.md files.

For the inverse, where you define a custom subagent that uses skills as reference material, see [Subagents](/docs/en/sub-agents#preload-skills-into-subagents).

#### Example: Research skill using Explore agent

This skill runs research in a forked Explore agent. The skill content becomes the task, and the agent provides tools optimized for codebase exploration:

```yaml theme={null}
---
name: deep-research
description: Research a topic thoroughly
context: fork
agent: Explore
---

Research $ARGUMENTS thoroughly:

1. Find relevant files using Glob and Grep
2. Read and analyze the code
3. Summarize findings with specific file references
```

When this skill runs:

1. A new isolated context is created
2. The subagent receives the skill content as its prompt (the "Research \$ARGUMENTS thoroughly" instructions)
3. The `agent` field determines the execution environment (model, tools, and permissions)
4. The subagent summarizes its results and returns them to your main conversation when it finishes

The `agent` field specifies which subagent configuration to use. Options include built-in agents (`Explore`, `Plan`, `general-purpose`) or any custom subagent from `.claude/agents/`. If omitted, uses `general-purpose`.

### Restrict Claude's skill access

By default, Claude can invoke any skill that doesn't have `disable-model-invocation: true` set. Invoking a skill that defines [`allowed-tools`](#pre-approve-tools-for-a-skill) grants Claude temporary access to those tools without per-use approval. Your [permission settings](/docs/en/permissions) still govern baseline approval behavior for all other tools. Claude Code ignores `allowed-tools` in a [skill from an MCP server](#skills-from-mcp-servers).

A few built-in commands are also available through the Skill tool, including `/init` and `/security-review`. Other built-in commands such as `/compact` aren't.

You can control which skills Claude invokes in these ways:

**Disable all skills** by denying the Skill tool in `/permissions`:

```text theme={null}
# Add to deny rules:
Skill
```

**Allow or deny specific skills** using [permission rules](/docs/en/permissions). When you add allow rules, Claude isn't limited to the skills they name.

```text theme={null}
# Allow rules: skip the prompt
Skill(commit)
Skill(review-pr *)

# Deny specific skills
Skill(deploy *)
```

Permission syntax: `Skill(name)` for exact match, `Skill(name *)` for prefix match with any arguments.

The table shows what a `deny` rule blocks beyond the name you write, by the kind of name in the rule.

| Your `deny` rule names | Example rule | Claude Code also blocks |
| :- | :- | :- |
| An alias | `Skill(review)` | The bundled `/code-review`, through its `/review` alias |
| An unqualified name | `Skill(deploy)` | A [nested skill](#where-skills-live) listed as `apps/web:deploy` |
| A [skill synced from claude.ai](#how-synced-skills-behave) | `Skill(anthropic-skills:deploy)` | That skill when Claude Desktop delivers it to a session as a plugin |
| The plugin form of a synced skill | `Skill(deploy:deploy)` | The synced skill |
| A skill in the [parameter form](/docs/en/permissions#match-by-input-parameter) | `Skill(skill:deploy)` | The skill whichever of its names Claude calls it by, including its alias and display name |

Before v2.1.260, Claude Code didn't block a nested skill listed under its qualified name when the deny rule named only the unqualified name.

Claude Code matches an `allow` rule only against the skill's own name and the name in Claude's invocation. To approve a [synced skill](#how-synced-skills-behave) without a prompt, add an `allow` rule with the name its `Use skill` prompt shows. These examples use names in the [reserved `anthropic-skills` namespace](#names-reserved-for-synced-skills):

* `Skill(anthropic-skills:pdf)` approves the synced `pdf` skill
* `Skill(anthropic-skills *)` approves every synced skill in that namespace
* `Skill(anthropic *)` doesn't cover `anthropic-skills:pdf`, because a prefix outside the namespace doesn't match the names inside it

For a [skill from an MCP server](#skills-from-mcp-servers), [set a rule for its server](/docs/en/mcp#block-a-servers-skills-or-ask-first) instead. You can't skip its prompt with an `allow` rule for the skill's name.

**Hide individual skills** by adding `disable-model-invocation: true` to their frontmatter. This removes the skill from Claude's context entirely.

> [!NOTE]
>
> With `user-invocable: false`, you can't invoke the skill, but Claude still can. To keep Claude from invoking it through the Skill tool, set `disable-model-invocation: true`.

### Override skill visibility from settings

The `skillOverrides` setting controls skill visibility from your [settings](/docs/en/settings) instead of the skill's own frontmatter. Use it for skills whose SKILL.md you don't want to edit, such as ones checked into a shared project repo. The `/skills` menu writes it for you: highlight a skill and press `Space` to cycle states, then `Esc` to save to `.claude/settings.local.json`.

Each key is a skill name and each value is one of four states:

| Value | Listed to Claude | In `/` menu |
| :- | :- | :- |
| `"on"` | Name and description | Yes |
| `"name-only"` | Name only | Yes |
| `"user-invocable-only"` | Hidden | Yes |
| `"off"` | Hidden | Hidden |

The `/skills` menu labels the `"user-invocable-only"` state `user-only`.

`"off"` also hides the skill from the command lists advertised to [Remote Control](/docs/en/remote-control) clients and to [Agent SDK](/docs/en/agent-sdk/skills#discover-available-commands) callers, in addition to the terminal `/` menu. Invoking a hidden skill by its full name returns the `skillOverrides` error instead of running it.

A skill that is absent from `skillOverrides` is treated as `"on"`. The example below collapses one skill to its name and turns another off entirely:

```json theme={null}
{
  "skillOverrides": {
    "legacy-context": "name-only",
    "deploy": "off"
  }
}
```

Some bundled skills have aliases, such as `checkup` for `/doctor`. If you set a `skillOverrides` entry under an alias in [managed settings](/docs/en/managed-settings) or in a file you pass with the `--settings` flag, Claude Code applies it to the skill behind the alias. You can only restrict a skill further through an alias, never make it more visible, and if you also set an entry under the skill's own name in managed settings, that entry takes precedence. Before v2.1.260, Claude Code didn't apply an entry under an alias to the skill in any settings source.

In user, project, and local settings, Claude Code matches entries against skill names only. If you set an entry for `review` there, it applies to a skill named `review`, not to the bundled `/code-review` through its `/review` alias.

> [!NOTE]
>
> Skills from plugins installed from a marketplace aren't affected by `skillOverrides`. Manage those through `/plugin` instead.

### Find unused skills

Every skill in the [skill listing](#skill-descriptions-are-cut-short) adds to your context on every turn. Run `/skill-doctor` to see what each of your skills costs and how often it gets used, so you can decide which ones to turn off. In an interactive session, the report opens in the `/plugin` manager's **Stats** tab. In [non-interactive mode](/docs/en/headless) with `-p`, Claude Code prints it as text.

The report covers the skills in your session other than bundled skills and enterprise skills. It flags skills in the listing that have never been invoked and says where to turn them off. Of the skills it tells you where to turn off, start with the ones that have the highest context cost. The report also lists plugins you haven't used recently.

`/skill-doctor` requires Claude Code v2.1.252 or later and isn't available in sessions that skip [feature-flag fetching](/docs/en/env-vars#features-that-need-feature-flag-fetching). If you run `/skill-doctor` over [Remote Control](/docs/en/remote-control) from your phone or browser, Claude Code replies [`Skill usage reports are not available on this connection.`](/docs/en/errors#skill-usage-reports-are-not-available-on-this-connection) instead. Run `/skill-doctor` in the terminal on the machine where the session is running.

## Evaluate and iterate on a skill

Seeing a skill trigger tells you Claude found it, not that it did what you intended. To know a skill is working, measure separately whether Claude invokes it on the prompts it should, and whether the output matches what you expect when it does.

The check for both is a baseline comparison. Collect a few realistic prompts, run each one in a fresh session with the skill available and again with it turned off, and compare the results. A fresh session matters because leftover context from authoring the skill will mask gaps in the written instructions.

How you turn the skill off for the second run depends on where it comes from:

* **Personal or project skill**: set it to `"off"` in [`skillOverrides`](#override-skill-visibility-from-settings).
* **Skill that a plugin provides**: use [`claude plugin eval`](/docs/en/plugin-evals#the-no-plugin-baseline), which repeats each run with no plugin loaded.

Two tools automate the baseline comparison. For a skill that ships in a [plugin](/docs/en/plugins/overview), [`claude plugin eval`](/docs/en/plugin-evals) runs each prompt in an isolated session with and without the plugin, scores it with graders you define or that it writes for you, and exits non-zero below a threshold so you can gate CI on it. For iterating on a single skill inside a Claude Code conversation, the skill-creator plugin below runs a similar loop with its own `evals/evals.json` format. The two formats aren't interchangeable.

### Run evals with skill-creator

The [`skill-creator` plugin](https://github.com/anthropics/claude-plugins-official/tree/main/plugins/skill-creator) automates the comparison loop inside Claude Code. In the VS Code extension or the desktop app, install it from the official marketplace by following [Install a plugin](/docs/en/plugins/install#install-a-plugin). In a terminal, start Claude Code by running `claude`, then enter this at its prompt:

```text theme={null}
/plugin install skill-creator@claude-plugins-official
```

If the install fails, match the message Claude Code reports:

* `Marketplace "claude-plugins-official" not found`: add the marketplace with `/plugin marketplace add anthropics/claude-plugins-official`, then retry the install.
* `Plugin "<name>" not found in marketplace "claude-plugins-official"`: your local copy of the marketplace catalog may be out of date. Refresh it with `/plugin marketplace update claude-plugins-official`, then retry the install. If the retry prints the same message, see [Plugin not found in marketplace](/docs/en/plugins/troubleshooting#plugin-not-found-in-marketplace).

If the install summary reports `Run /reload-plugins to apply.`, Claude Code then runs that reload for you. If the reload warns that your next message would re-read the conversation, run `/reload-plugins --force` to make the plugin's skills available in the current session. Then ask Claude to evaluate an existing skill, for example `evaluate my summarize-changes skill with skill-creator`. The plugin walks you through writing test cases and runs the loop:

* **Test cases**: stores prompts, input files, and expected behavior in `evals/evals.json` inside the skill directory
* **Isolated runs**: spawns a [subagent](/docs/en/sub-agents) per test case so each run starts with a clean context, and records token count and duration
* **Grading**: checks each assertion against the output and writes pass or fail with evidence to `grading.json`
* **Benchmark**: aggregates pass rate, time, and tokens for with-skill versus without-skill into `benchmark.json` so you can compare the pass-rate improvement against the token and time overhead
* **Version comparison**: runs a blind A/B between two versions of the skill so you can confirm an edit is an improvement before committing it
* **Description tuning**: generates should-trigger and should-not-trigger prompts, measures the hit rate, and proposes description edits when the skill activates on the wrong requests
* **Review viewer**: opens an HTML report where you inspect each output and record qualitative feedback that the next iteration reads

For the eval file format and the full iteration workflow, see [Evaluating skill output quality](https://agentskills.io/skill-creation/evaluating-skills) on agentskills.io. For background on the benchmark and comparison modes, see the [skill-creator announcement](https://claude.com/blog/improving-skill-creator-test-measure-and-refine-agent-skills).

## Share skills

Skills can be distributed at different scopes depending on your audience:

* **Project skills**: Commit `.claude/skills/` to version control
* **Plugins**: Create a `skills/` directory in your [plugin](/docs/en/plugins/overview)
* **Managed**: Deploy organization-wide through [managed settings](/docs/en/managed-settings)

## Troubleshooting

### Skill not triggering

If Claude doesn't use your skill when expected:

1. Check the description includes keywords users would naturally say
2. Verify the skill appears in `What skills are available?`
3. Try rephrasing your request to match the description more closely
4. Invoke it directly with `/skill-name` if the skill is user-invocable
5. If `/skill-name` isn't recognized either, check whether Claude Code [refused the skill's name](#characters-a-skill-name-cant-hold)
6. If the skill sets the `paths` field, see [Skill paths don't match](#skill-paths-dont-match)

If the frontmatter YAML is malformed, Claude Code loads the skill body with empty metadata, so `/skill-name` still works but Claude can't match against your `description`. Run with `--debug` to see the parse error.

If the skill ships in a plugin, you can measure how often it triggers across realistic prompts rather than checking one at a time: write an eval case with a [`tool_used: Skill` grader](/docs/en/plugin-evals#create-your-first-eval-suite) and run it with `claude plugin eval` after each description change.

To find `SKILL.md` files whose frontmatter doesn't parse, run [`claude plugin validate`](/docs/en/plugins/cli-reference#validate-a-directory) on the skills directory, for example `claude plugin validate .claude/skills` for project skills or `claude plugin validate ~/.claude/skills` for personal skills. Requires Claude Code v2.1.233 or later.

### Skill paths don't match

If a skill that sets the `paths` field doesn't activate, check that its patterns are relative to your [primary working directory](/docs/en/permissions#working-directories). Also check that the files Claude reads, edits, or writes are inside that directory. Check against Claude's current directory instead when:

* A subagent from the Agent tool or from a workflow works on the files
* You're outside a Git repository
* Claude ran `cd` into a directory you added outside your primary one, or into a nested repository or worktree

To have the skill activate for files in a sibling git worktree, start Claude Code in that worktree or [move the session there with `/cd`](/docs/en/permissions#move-the-session-to-another-directory). If you add the worktree with `/add-dir`, also ask Claude to `cd` there.

### Skill triggers too often

If Claude uses your skill when you don't want it:

1. Make the description more specific
2. Add `disable-model-invocation: true` if you only want manual invocation

### Claude stops following a skill

When Claude follows a skill in its first response and stops following it later, the fix depends on what it skipped or whether the conversation was compacted:

* **Claude skipped a rule that must hold every time**: move the rule into a [hook](/docs/en/hooks-guide) in a [settings file](/docs/en/hooks#hook-locations) or a plugin's `hooks/hooks.json`. Claude Code runs that hook when its event occurs, such as before a file edit, whether or not Claude is following the skill.
* **Claude skipped guidance it should apply with judgment**: word the guidance so it applies to the whole task, for example "Run the tests after every edit" rather than "Run the tests". Claude Code adds the skill's content to the conversation when the skill is invoked and [doesn't re-read the file](#skill-content-lifecycle) on later turns.
* **The conversation was compacted**: invoke the skill again to restore its full content. After [compaction](/docs/en/how-claude-code-works#when-context-fills-up), Claude Code [can keep only the start of an invoked skill](#skill-content-lifecycle), so put the most important instructions near the top of `SKILL.md`.

### Skill descriptions are cut short

Claude Code loads a listing of skill names and descriptions into context so Claude knows what's available. The listing always contains every skill name, but if you have many skills, Claude Code drops some descriptions to fit the listing's character budget, which removes the keywords Claude needs to match your request. The budget scales at 1% of the model's context window. When the listing overflows, Claude Code drops descriptions starting with the skills you invoke least, so the skills you use most keep their full text.

Run `/doctor` for an estimate of the listing's context cost and its biggest contributors. To find skills worth turning off, run [`/skill-doctor`](#find-unused-skills). When the listing exceeds its budget, Claude Code also writes a warning to the debug log, visible with [`--debug`](/docs/en/cli-reference#cli-flags).

The Skills row in `/context` reports the size of the listing after the budget is applied, so it matches what the model receives. Before v2.1.196, the row counted the full text of every description and could show a value several times larger than the configured budget.

To raise the budget, set the [`skillListingBudgetFraction`](/docs/en/settings-reference#skilllistingbudgetfraction) setting (for example, `0.02` = 2%) or the `SLASH_COMMAND_TOOL_CHAR_BUDGET` environment variable to a fixed character count. To free budget for other skills, set low-priority entries to `"name-only"` in [`skillOverrides`](#override-skill-visibility-from-settings) so they list without a description. You can also trim the `description` and `when_to_use` text at the source: put the key use case first, since each entry's combined text is capped at 1,536 characters regardless of budget. The cap is configurable with [`skillListingMaxDescChars`](/docs/en/settings-reference#skilllistingmaxdescchars).

### Angle brackets in a skill description show as `&lt;` and `&gt;`

Claude Code displays `<` and `>` in the `description` and `when_to_use` fields as `&lt;` and `&gt;`. To show a placeholder such as `<branch>`, use square brackets or [`argument-hint`](#frontmatter-reference):

* **Square brackets**: replace `<branch>` with `[branch]`, which displays as typed
* **`argument-hint`**: move the placeholder to a new `argument-hint: <branch>` line. It shows after the command name. If you also upload the skill to claude.ai or the Skills API, [check whether `argument-hint` is accepted there](#using-skill-frontmatter-outside-claude-code) first.

### Personal skills disappeared

If skill folders you created in `~/.claude/skills/` are gone, look in `~/.claude/skills/.trash/`.

Before v2.1.280, a file named `manifest.json` in `~/.claude/skills/` caused Claude Code to move the skill folders that file listed into a timestamped folder under `~/.claude/skills/.trash/`, and those skills stopped loading.

> [!TIP]
>
> To restore a skill, move its folder from the timestamped folder back into `~/.claude/skills/`. Do this before Claude Code [deletes it](/docs/en/claude-directory#cleaned-up-automatically).

## Related resources

* **[Debug your configuration](/docs/en/debug-your-config)**: diagnose why a skill isn't appearing or triggering
* **[Evaluating skill output quality](https://agentskills.io/skill-creation/evaluating-skills)**: the eval file format and iteration workflow on agentskills.io
* **[Skill authoring best practices](https://platform.claude.com/docs/en/agents-and-tools/agent-skills/best-practices)**: writing guidance that applies across Claude products
* **[Subagents](/docs/en/sub-agents)**: delegate tasks to specialized agents
* **[Plugins](/docs/en/plugins/overview)**: package and distribute skills with other extensions
* **[Hooks](/docs/en/hooks)**: automate workflows around tool events
* **[Memory](/docs/en/memory)**: manage CLAUDE.md files for persistent context
* **[Commands](/docs/en/commands)**: reference for built-in commands and bundled skills
* **[Permissions](/docs/en/permissions)**: control tool and skill access
* **[Claude Tag skills](https://claude.com/docs/claude-tag/admins/skills-repo)**: project skills committed to a repo also load when that repo is used in a Claude Tag channel