# Create custom subagents
Source: https://code.claude.com/docs/en/sub-agents

Create and use specialized AI subagents in Claude Code for task-specific workflows and improved context management.

Subagents are specialized AI assistants that handle specific types of tasks. Use one when a side task would flood your main conversation with search results, logs, or file contents you won't reference again: the subagent does that work in its own context and returns only the summary. Define a custom subagent when you keep spawning the same kind of worker with the same instructions.

Each subagent runs in its own context window with a custom system prompt, specific tool access, and your [permission rules](/docs/en/permissions). It also sends its own requests, which count toward the same [usage limits](/docs/en/costs#plan-usage-breakdown) as your main conversation. To see how a subagent saves context, open the [context window visualization](/docs/en/context-window).

> [!NOTE]
>
> Subagents work within a single session. To work across several sessions, see [Run agents in parallel](/docs/en/agents).

Claude uses each subagent's description to decide when to delegate tasks. Write a clear one, and keep it short because descriptions take up context.

When the combined descriptions of your subagents other than the built-in ones exceed 15,000 tokens, Claude Code shows a [warning](/docs/en/errors#agent-descriptions-are-over-the-15000-token-limit). Trim the `description` fields of your subagents, and move detail into each subagent's system prompt, which only loads when that subagent runs.

## Built-in subagents

Claude Code includes built-in subagents that Claude automatically uses when appropriate. Each inherits the parent conversation's permission rules; most run with a restricted tool set.

Explore and Plan start without your CLAUDE.md files and the git status snapshot to keep research fast and inexpensive. For the full breakdown of what reaches a subagent, see [what loads at startup](#what-loads-at-startup).

> [tab] Explore
>
> A fast agent optimized for searching and analyzing codebases.
>
> * **Model**: the [parent conversation's](#which-model-a-nested-subagent-runs-on) model. When the parent conversation runs Fable, Explore runs on Opus or stays on Fable, based on how you connect.
>   * With a Claude subscription, an Anthropic Console account, or an [LLM gateway](/docs/en/llm-gateway) reached through `ANTHROPIC_BASE_URL`, Explore runs on the Opus model that the [`opus` alias](/docs/en/model-config#model-aliases) resolves to.
>   * On Amazon Bedrock, Google Cloud's Agent Platform, Microsoft Foundry, [Claude Platform on AWS](/docs/en/claude-platform-on-aws), or a [Claude apps gateway](/docs/en/claude-apps-gateway), Explore stays on Fable.
> * **Tools**: includes Bash and MCP tools; excludes Edit, Write, and NotebookEdit
> * **Purpose**: file discovery, code search, codebase exploration
>
> A [user or project subagent](#choose-the-subagent-scope) named `Explore` overrides the built-in and keeps its own `model` field, so define one with `model: haiku` to run exploration on a lower-cost model. On a self-hosted runner with [`--trust-workspace false`](/docs/en/self-hosted-environments-reference#runner-cli-flags), Claude Code v2.1.349 and later ignore a project subagent that has a built-in name. To force one model onto every subagent, Explore included, see [Run every subagent on one model](#run-every-subagent-on-one-model).
>
> Claude delegates to Explore when it needs to search or understand a codebase without making changes. This keeps exploration results out of your main conversation context.
>
> When invoking Explore, Claude specifies a thoroughness level: **quick** for targeted lookups, **medium** for balanced exploration, or **very thorough** for comprehensive analysis.

> [tab] Plan
>
> A planning agent Claude can use during [plan mode](/docs/en/permission-modes#analyze-before-you-edit-with-plan-mode) to design an implementation.
>
> * **Model**: inherits from the [parent conversation](#which-model-a-nested-subagent-runs-on), unless you set `CLAUDE_CODE_SUBAGENT_MODEL` and [force it onto every subagent](#run-every-subagent-on-one-model)
> * **Tools**: includes Bash and MCP tools; excludes Edit, Write, and NotebookEdit
> * **Purpose**: designing implementation plans

> [tab] General-purpose
>
> A capable agent for complex, multi-step tasks that require both exploration and action.
>
> * **Model**: the parent conversation's model by default, following the [model order](#choose-a-model)
> * **Tools**: every tool [available to subagents](#available-tools)
> * **Purpose**: complex research, multi-step operations, code modifications
>
> Claude delegates to general-purpose when the task requires both exploration and modification, complex reasoning to interpret results, or multiple dependent steps.

> [tab] Other
>
> Claude Code includes additional helper agents for specific tasks.
>
> | Agent | Model | When Claude uses it |
> | :- | :- | :- |
> | claude | None of its own; follows the [model order](#choose-a-model) when Claude spawns it as a subagent | When a task doesn't fit a more specialized agent. A catch-all with every tool [available to subagents](#available-tools). Also the default agent for a dispatched [background session](/docs/en/agent-view); [which permission mode it starts in](/docs/en/agent-view#permission-mode-model-and-effort) depends on how the session was started |
> | statusline-setup | Sonnet | When you run `/statusline` to configure your status line |
> | claude-code-guide | Haiku. The agent can switch if the [default Haiku](/docs/en/model-config#model-aliases) isn't available in your cloud provider account or [LLM gateway](/docs/en/llm-gateway) and you haven't [pinned one](/docs/en/model-config#pin-models-for-third-party-deployments). It can then use the [`CLAUDE_CODE_SUBAGENT_MODEL`](#choose-a-model) variable's value, or else your conversation's model | When you ask questions about Claude Code features |
> | web-fetch | Haiku, or the model of the conversation that starts it [when it can't use Haiku](/docs/en/tools-reference#which-model-the-web-fetch-subagent-runs-on) | When Claude reads a web page in a [session that uses this subagent](/docs/en/tools-reference#web-fetch-subagent) |

Built-in subagents are registered by default in interactive sessions. You can restrict them with a deny rule or an environment variable:

* To stop Claude from starting a specific built-in subagent with the [Agent tool](/docs/en/tools-reference#agent-tool-behavior), add a deny rule as shown in [Disable specific subagents](#disable-specific-subagents).
* To stop Claude from using the Agent tool to start these built-in subagents or your custom subagents, add the tool name `Agent` to the [`permissions.deny`](/docs/en/permissions#tool-specific-permission-rules) array.
* To remove only the built-in `Explore` and `Plan` subagents, set [`CLAUDE_CODE_DISABLE_EXPLORE_PLAN_AGENTS=1`](/docs/en/env-vars). Claude reads and explores files directly instead of delegating to them. Requires Claude Code v2.1.198 or later.
* In [non-interactive mode](/docs/en/headless) and the [Agent SDK](/docs/en/agent-sdk/overview), set [`CLAUDE_AGENT_SDK_DISABLE_BUILTIN_AGENTS=1`](/docs/en/env-vars) to remove all built-in types and supply only your own.

An Agent tool call that omits `subagent_type` fails with [`subagent_type is required`](/docs/en/errors#subagent-type-is-required) when the session has no `general-purpose` subagent to fall back on.

Beyond these built-in subagents, you can create your own with custom prompts, tool restrictions, permission modes, hooks, and skills.

## Quickstart: create your first subagent

Subagents are Markdown files with YAML frontmatter. To create one, ask Claude to write it for you, or [write the file yourself](#write-subagent-files).

This walkthrough creates a user-level subagent that reviews code and suggests improvements.

**1. Ask Claude to create the subagent**

In Claude Code, describe the subagent you want and where to save it:

```text wrap theme={null}
Create a personal code-improver subagent in ~/.claude/agents/ that scans
files and suggests improvements for readability, performance, and best
practices. It should explain each issue, show the current code, and
provide an improved version. Make it read-only and have it use Sonnet.
```

Claude writes the file with a `name`, a `description`, a `tools` list, a `model`, and a system prompt.

**2. Review the file**

Open `~/.claude/agents/code-improver.md` and confirm the frontmatter matches what you asked for. The result looks like this:

```markdown theme={null}
---
name: code-improver
description: Scans files and suggests improvements for readability, performance, and best practices. Use after writing or modifying code.
tools: Read, Grep, Glob
model: sonnet
---

You are a code improvement specialist. For each issue you find, explain
the problem, show the current code, and provide an improved version.
```

Because the file lives in `~/.claude/agents/`, the subagent is available in every project on your machine. To scope it to one project instead, move it to that project's `.claude/agents/` directory. [Choose the subagent scope](#choose-the-subagent-scope) compares the two.

**3. Try it out**

Ask Claude to delegate to the new subagent:

```text wrap theme={null}
Use the code-improver agent to suggest improvements in this project
```

Claude delegates to your new subagent, which scans the codebase and returns improvement suggestions. In the transcript, the delegation appears as a tool call row showing the subagent's name followed by a short task description, such as `code-improver(Suggest code improvements)`.

If Claude can't find the new subagent, restart Claude Code and try again.

> [!NOTE]
>
> Running `/agents` prints a reminder to ask Claude or edit `.claude/agents/` and `~/.claude/agents/` directly.
> On Claude Code v2.1.197 and earlier, `/agents` opens an interactive wizard with a **Running** tab that lists live subagents and a **Library** tab for creating, editing, and deleting them.&#x20;

## Configure subagents

A subagent's file location determines who it's available to, and its frontmatter determines what it can do.

### Choose the subagent scope

Store subagent files in different locations depending on scope. When multiple subagents share the same name, Claude Code uses the one from the higher-priority location.

| Location | Scope | Priority | How to create |
| :- | :- | :- | :- |
| Managed settings | Organization-wide | 1 (highest) | Deployed via [managed settings](/docs/en/settings) |
| `--agents` CLI flag | Current session | 2 | Pass JSON when launching Claude Code |
| `.claude/agents/` | Current project | 3 | Ask Claude, or create the file manually |
| `~/.claude/agents/` | All your projects | 4 | Ask Claude, or create the file manually |
| Plugin's `agents/` directory | Where plugin is enabled | 5 (lowest) | Installed with [plugins](/docs/en/plugins/overview) |

**Project subagents** (`.claude/agents/`) are ideal for subagents specific to a codebase. Check them into version control so your team can use and improve them collaboratively.

Project subagents are discovered by walking up from the current working directory, so every `.claude/agents/` between there and the repository root is scanned. When more than one of these nested directories defines the same `name`, Claude Code uses the definition closest to the working directory.

When you add a directory with `--add-dir` or `/add-dir`, Claude Code also loads its `.claude/agents/` folder, alongside your project subagents. See [Additional directories](/docs/en/permissions#additional-directories-grant-file-access-not-configuration) for which other configuration types load from `--add-dir`. To share subagents across projects without `--add-dir`, use `~/.claude/agents/` or a [plugin](/docs/en/plugins/overview).

**User subagents** (`~/.claude/agents/`) are personal subagents available in all your projects.

Claude Code scans `.claude/agents/` and `~/.claude/agents/` recursively, so you can organize definitions into subfolders such as `agents/review/` or `agents/research/`. The subdirectory path doesn't affect how a subagent is identified or invoked, because identity comes only from the `name` frontmatter field.

> [!NOTE]
>
> Keep `name` values unique across subfolders. If two files under the same `.claude/agents/` directory declare the same name, Claude Code loads only one of them. The [`/doctor`](/docs/en/commands#all-commands) setup checkup reports files in the same directory that share a name and proposes renaming or removing all but one.

Plugin `agents/` directories are also scanned recursively. Unlike project and user scopes, a subfolder inside a plugin's `agents/` directory becomes part of the [scoped identifier](#invoke-subagents-explicitly): a file at `agents/review/security.md` in plugin `my-plugin` registers as `my-plugin:review:security`.

**CLI-defined subagents** are passed as JSON when launching Claude Code. They exist only for that session and aren't saved to disk, making them useful for quick testing or automation scripts. You can define multiple subagents in a single `--agents` call:

> [tab] macOS, Linux, WSL
>
> ```bash theme={null}
> claude --agents '{
>   "code-reviewer": {
>     "description": "Expert code reviewer. Use proactively after code changes.",
>     "prompt": "You are a senior code reviewer. Focus on code quality, security, and best practices.",
>     "tools": ["Read", "Grep", "Glob", "Bash"],
>     "model": "sonnet"
>   },
>   "debugger": {
>     "description": "Debugging specialist for errors and test failures.",
>     "prompt": "You are an expert debugger. Analyze errors, identify root causes, and provide fixes."
>   }
> }'
> ```

> [tab] Windows PowerShell
>
> ```powershell theme={null}
> claude --agents @'
> {
>   "code-reviewer": {
>     "description": "Expert code reviewer. Use proactively after code changes.",
>     "prompt": "You are a senior code reviewer. Focus on code quality, security, and best practices.",
>     "tools": ["Read", "Grep", "Glob", "Bash"],
>     "model": "sonnet"
>   },
>   "debugger": {
>     "description": "Debugging specialist for errors and test failures.",
>     "prompt": "You are an expert debugger. Analyze errors, identify root causes, and provide fixes."
>   }
> }
> '@
> ```

In [non-interactive mode](/docs/en/headless), `--agents` also accepts the path to a JSON file holding the same object, for definitions too large to pass on the command line. For example, `claude -p --agents ./agents.json "Review my changes"` reads the definitions from that file. In an interactive session, Claude Code refuses a file path. The file form requires Claude Code v2.1.281 or later.

Each top-level key in the JSON is an agent's name, and its value is that agent's definition. Don't start a name with `-`. A definition takes these fields:

* **`prompt`**: the agent's system prompt, equivalent to the markdown body in file-based subagents. `prompt` may be empty. If you select an agent with an empty `prompt` and no `memory` field as the session's agent with `--agent`, the session's system prompt is left unchanged. An empty `prompt` requires Claude Code v2.1.281 or later.
* **[Frontmatter fields](#supported-frontmatter-fields)**: `description`, `tools`, `disallowedTools`, `model`, `permissionMode`, `mcpServers`, `hooks`, `maxTurns`, `autoCompactWindow`, `skills`, `initialPrompt`, `memory`, `effort`, `background`, `omitClaudeMd`, and `isolation`.
* **Ignored fields**: `color` and `experimental` aren't accepted here and are ignored rather than rejected.

For what Claude Code does with a value it can't load, and the flags and environment variable that skip that check, see [`Invalid --agents configuration`](/docs/en/errors#invalid-agents-configuration).

**Managed subagents** are deployed by organization administrators. Place markdown files in `.claude/agents/` inside the [managed settings directory](/docs/en/managed-settings#delivery-mechanisms), using the same frontmatter format as project and user subagents. Managed definitions take precedence over project and user subagents with the same name.

**Plugin subagents** come from [plugins](/docs/en/plugins/overview) you've installed. They load automatically alongside your custom subagents and appear in the @-mention typeahead under their scoped name. See the [plugin components reference](/docs/en/plugins/components#agents) for details on creating plugin subagents.

> [!NOTE]
>
> For security reasons, plugin subagents don't support the `hooks`, `mcpServers`, or `permissionMode` frontmatter fields. These fields are ignored when loading agents from a plugin. If you need them, copy the agent file into `.claude/agents/` or `~/.claude/agents/`. You can also add rules to [`permissions.allow`](/docs/en/settings-reference#permissions-allow) in `settings.json` or `settings.local.json`, but these rules apply to the entire session, not only the plugin subagent.
>
> If you're the plugin's author, ship the hooks in the plugin's [`hooks/hooks.json`](/docs/en/plugins/components#hooks) and the MCP servers in its [`.mcp.json`](/docs/en/plugins/components#mcp-servers) instead. They apply whenever the plugin is enabled rather than only inside the subagent.

You can also reuse a subagent definition as an [agent team](/docs/en/agent-teams) teammate: name the subagent type when you ask Claude to spawn the teammate, and Claude Code applies parts of that definition to it. [Use subagent definitions for teammates](/docs/en/agent-teams#use-subagent-definitions-for-teammates) says which scopes and which parts apply in each display mode.

### Write subagent files

Subagent files use YAML frontmatter for configuration, followed by the system prompt in Markdown:

> [!NOTE]
>
> Claude Code watches `~/.claude/agents/` and `.claude/agents/`. When you add or edit a subagent file on disk, or ask Claude to write one for you, Claude Code detects the change within a few seconds and the next delegation uses the updated definition, with no restart needed.
>
> Some cases still need a restart:
>
> * Claude Code doesn't watch `.claude/agents/` inside directories added with `--add-dir` or `/add-dir`, so after adding or editing a subagent there, restart to load the change.
> * Sessions started with `--disable-slash-commands` don't watch these directories at all.

```markdown .claude/agents/code-reviewer.md theme={null}
---
name: code-reviewer
description: Reviews code for quality and best practices
tools: Read, Glob, Grep
model: sonnet
---

You are a code reviewer. When invoked, analyze the code and provide
specific, actionable feedback on quality, security, and best practices.
```

The frontmatter defines the subagent's metadata and configuration. The body becomes the system prompt that guides the subagent's behavior. Subagents receive this system prompt plus basic environment details like the working directory, not the Claude Code system prompt.

In [non-interactive mode](/docs/en/headless), pass [`--append-subagent-system-prompt`](/docs/en/cli-reference#cli-flags) to append your text to the end of every subagent's system prompt, nested subagents included, apart from a [forked subagent](#fork-the-current-conversation), which reuses the conversation's own prompt. Requires Claude Code v2.1.205 or later. If your text is too long to pass on the command line, save it to a file and pass the path with `--append-subagent-system-prompt-file` instead. The file flag requires Claude Code v2.1.261 or later.

#### Where subagent commands run

A subagent starts in the main conversation's current directory when that's inside the session's [working directories](/docs/en/permissions#working-directories). Within a subagent, `cd` commands don't persist between Bash or PowerShell tool calls and don't affect the main conversation's working directory.

To run a subagent in its own [git worktree](/docs/en/worktrees), set [`isolation: worktree`](#supported-frontmatter-fields). Its Bash and PowerShell commands then fail with an error if their working directory resolves to your main checkout. For the other checks on a subagent in a worktree, and what they miss, see [How Claude Code enforces isolation](/docs/en/worktrees#how-claude-code-enforces-isolation).

### Frontmatter reference

Configure a subagent with YAML [frontmatter](/docs/en/glossary#frontmatter) between `---` markers at the top of its file, and write its system prompt as Markdown after the closing `---`. Only `name` and `description` are required.

Multi-word field names use camelCase, such as `maxTurns` and `disallowedTools`, and must match the table exactly: Claude Code ignores a field it doesn't recognize without reporting an error.

* To find a misspelled top-level field in a subagent that loaded, run [`claude --debug`](/docs/en/cli-reference#cli-flags) in your shell and search the debug log at `~/.claude/debug/<session-id>.txt` for `does not recognize or apply`. Requires Claude Code v2.1.296 or later.
* To find out why a subagent file didn't load, see [Subagent files Claude Code skips](#subagent-files-claude-code-skips).

| Field | Required | Description |
| :- | :- | :- |
| `name` | Yes | Unique identifier of at most 256 characters, such as `code-reviewer` or `reviewer-v2`. [Hooks](/docs/en/hooks#subagentstart) receive this value as `agent_type`. The filename doesn't have to match. Names can't contain `:`, which is reserved for [plugin-scoped identifiers](/docs/en/plugins/overview) such as `my-plugin:reviewer` |
| `description` | Yes | When Claude should delegate to this subagent |
| `tools` | No | [Tools](#available-tools) the subagent can use, as a comma-separated string such as `Read, Grep, Bash` or a YAML list. Inherits every tool available to subagents if omitted. If no entry in the list resolves to a tool, the subagent usually [fails to launch](/docs/en/errors#agent-would-be-spawned-with-zero-tools) with an error naming the entries. To preload Skills into context, use the `skills` field rather than listing `Skill` here |
| `disallowedTools` | No | Tools to deny, removed from inherited or specified list. Same format as `tools`. An entry with a specifier, such as `Bash(git push *)`, still [removes the whole tool](#restrict-which-tools-a-subagent-can-use) |
| `model` | No | [Model](#choose-a-model) to use: `sonnet`, `opus`, `haiku`, `fable`, a full model ID such as `claude-opus-5-5`, or `inherit`. When you omit it, Claude Code picks the model in the [subagent model order](#choose-a-model) |
| `permissionMode` | No | [Permission mode](#permission-modes): `default`, `acceptEdits`, `auto`, `dontAsk`, `bypassPermissions`, `plan`, or `manual` as an alias for `default`. Ignored for [plugin subagents](#choose-the-subagent-scope) |
| `maxTurns` | No | Maximum number of agentic turns before the subagent stops. When the subagent reaches the limit, Claude Code returns its output marked as partial, and Claude can [resume it](#resume-subagents) to continue. The partial marking requires Claude Code v2.1.246 or later |
| `autoCompactWindow` | No | Lower the [auto-compact window](#subagent-auto-compact-window) for this subagent to a token count of `100000` or more. Requires Claude Code v2.1.296 or later |
| `skills` | No | [Skills](/docs/en/skills) to preload into the subagent's context at startup. The full skill content is injected, not only the description. Subagents can still invoke unlisted project, user, and plugin skills through the Skill tool |
| `mcpServers` | No | [MCP servers](/docs/en/mcp) to add to any that this subagent inherits. Each entry is the name of an already-configured server, such as `"slack"`, or an inline definition with the server name as key and a full [MCP server config](/docs/en/mcp#installing-mcp-servers) as value. Ignored for [plugin subagents](#choose-the-subagent-scope) |
| `hooks` | No | [Lifecycle hooks](#define-hooks-for-subagents) scoped to this subagent. Ignored for [plugin subagents](#choose-the-subagent-scope) |
| `memory` | No | [Persistent memory scope](#enable-persistent-memory): `user`, `project`, or `local`. Enables cross-session learning |
| `background` | No | Set to `true` to keep this subagent in the background even when Claude asks to wait for it. By default, custom subagents Claude spawns from the main conversation already [start in the background](#run-subagents-in-foreground-or-background) |
| `omitClaudeMd` | No | Set to `true` to start this subagent without the user, project, and local CLAUDE.md files in its [initial context](#what-loads-at-startup); [managed policy files](/docs/en/memory#how-claude-md-files-load) still load, except for [managed subagents](#choose-the-subagent-scope). Use it for subagents that take everything they need from the delegation prompt. Ignored when the agent runs as the main session agent via `--agent` or the `agent` setting. Requires Claude Code v2.1.271 or later |
| `effort` | No | Effort level when this agent runs as a subagent. Overrides the session effort level, but not the [`CLAUDE_CODE_EFFORT_LEVEL`](/docs/en/env-vars#variables) environment variable. Options: `low`, `medium`, `high`, `xhigh`, `max`; available levels depend on the model. See [Choose an effort level](#choose-an-effort-level) |
| `isolation` | No | Set to `worktree` to run the subagent in a temporary [git worktree](/docs/en/worktrees). By default, the worktree branches from your [default branch](/docs/en/worktrees#choose-the-base-branch) rather than the parent session's `HEAD`. Claude Code [can remove the worktree](/docs/en/worktrees#isolate-subagents-with-worktrees) if the subagent leaves it unchanged |
| `color` | No | Display color for the subagent in the task list and transcript. Accepts `red`, `blue`, `green`, `yellow`, `purple`, `orange`, `pink`, or `cyan` |
| `initialPrompt` | No | Auto-submitted as the first user turn when this agent runs as the main session agent (via `--agent` or the `agent` setting). [Commands](/docs/en/commands) and [skills](/docs/en/skills) are processed. Prepended to any user-provided prompt. Ignored for [plugin subagents](#choose-the-subagent-scope) |
| `experimental` | No | Map of experimental options. Set its `cacheTtl` key to `5m` or `1h` to choose the [prompt cache lifetime](/docs/en/prompt-caching#choose-the-ttl-yourself) for this subagent's requests, at the frontmatter's place in the [cache lifetime precedence](/docs/en/prompt-caching#choose-the-ttl-yourself). Claude Code ignores any other value, ignores `1h` while your Claude subscription is using usage credits, and reads the field only from subagent files. Requires Claude Code v2.1.248 or later |

Write `cacheTtl` inside the `experimental` map, not at the top level of the frontmatter.

```yaml theme={null}
---
name: repo-auditor
description: Audits a large repository and reports what it finds
experimental:
  cacheTtl: 1h
---
```

#### Subagent files Claude Code skips

Claude Code skips a file in a project, user, or managed `agents` directory, or in one under a directory you add with `--add-dir`, when the frontmatter has any of these problems:

* **No `name`**: Claude Code treats the file as documentation kept beside your agents.
* **An opening `---` that isn't the file's first line**: Claude Code reads the file as having no frontmatter and treats it as documentation.
* **A `name` that starts with `-`, contains `:`, or is longer than 256 characters**: Claude Code skips the file and writes an error to the debug log.
* **A `name` but no `description`**: Claude Code skips the file and writes the reason to the debug log.
* **YAML that doesn't parse**: Claude Code reads no fields from the file, skips it, and writes the parse error to the debug log.

To see the debug log, run Claude Code with `--debug`.

A [plugin subagent](/docs/en/plugins/components#agents) whose frontmatter has no `name` or doesn't parse can still load, under its filename.

##### Check an `agents` directory before a session

To find files in an `agents` directory whose frontmatter doesn't parse, run `claude plugin validate` against the directory, for example `.claude/agents` or `~/.claude/agents`. Claude Code checks only [the directory you name](/docs/en/plugins/cli-reference#validate-a-directory), and doesn't flag a file whose frontmatter parses but has no `name`.

### Choose a model

By default, a subagent you define runs on the same model as the conversation that starts it. To choose its model yourself, set the [`model`](#supported-frontmatter-fields) field in its definition to one of these values:

* **Model alias**: `sonnet`, `opus`, `haiku`, or `fable`
* **Full model ID**: a value the [`--model`](/docs/en/cli-reference#cli-flags) flag accepts, such as `claude-opus-5-5` or `claude-sonnet-5`
* **`inherit`**: the main conversation's model, or the spawning subagent's model for a [nested subagent](#which-model-a-nested-subagent-runs-on)

When more than one source sets a model, Claude Code uses the first in this order:

1. The per-invocation `model` parameter, which Claude can pass when it starts the subagent. On an Agent tool call, the parameter takes a model alias, not a full model ID or `inherit`.
2. The `model` field in the subagent's definition, including `inherit`
3. The [`CLAUDE_CODE_SUBAGENT_MODEL`](/docs/en/model-config#environment-variables) environment variable
4. The main conversation's model, or the spawning subagent's model for a nested subagent

If Claude passed an alias, the subagent keeps that alias when it [resumes or receives a follow-up message](#resume-subagents). If an installed [mod](/docs/en/plugins/mods/overview) sets a model in its [`agent.spawn`](/docs/en/plugins/mods/reference#subagents) hook, Claude Code uses that model in place of the per-invocation parameter.

Setting `CLAUDE_CODE_SUBAGENT_MODEL` by itself doesn't change the model the built-in Explore and Plan subagents run on. To change it, see [Run every subagent on one model](#run-every-subagent-on-one-model).

#### Which model a nested subagent runs on

By default, a [nested subagent](#let-subagents-spawn-their-own-subagents) you define runs on the model of its parent, the subagent that spawned it. To run the nested subagent on another model, set its `model` field to that model.

For example, suppose your main conversation runs on Opus and starts a reviewer subagent on Haiku. By default, these subagents run on Haiku when the reviewer spawns them:

* A subagent with `model: inherit` or no `model` field
* The built-in Explore, Plan, and general-purpose subagents
* A [fork](#fork-the-current-conversation)

#### Check a subagent's model

To check which model a subagent is running on, run [`/tasks`](/docs/en/commands). Claude Code names the model on the subagent's row, and adds the [effort level](/docs/en/model-config#adjust-effort-level) set for that subagent, if any. Requires Claude Code v2.1.242 or later.

#### Run every subagent on one model

To apply one model to every subagent, [teammate](/docs/en/agent-teams#specify-teammates-and-models), and [workflow agent](/docs/en/workflows), set `CLAUDE_CODE_SUBAGENT_MODEL` to that model and `CLAUDE_CODE_SUBAGENT_MODEL_FORCE` to `1`. Requires Claude Code v2.1.257 or later.

For example, to run every subagent on Haiku, set both variables in the `env` block of a [settings file](/docs/en/settings):

```json theme={null}
{
  "env": {
    "CLAUDE_CODE_SUBAGENT_MODEL": "haiku",
    "CLAUDE_CODE_SUBAGENT_MODEL_FORCE": "1"
  }
}
```

To check that the setting took effect, run [`/tasks`](/docs/en/commands) while a subagent is running. The subagent's row shows the model it runs on.

While `CLAUDE_CODE_SUBAGENT_MODEL_FORCE` is [on](/docs/en/env-vars), Claude Code ignores the `model` field in subagent definitions, and Claude can't pass a model when it starts a subagent. The following subagents still run on their parent conversation's model:

* A [fork](#fork-the-current-conversation)
* A [skill that runs in a subagent](/docs/en/skills#run-skills-in-a-subagent) with `model: inherit`

If you set only `CLAUDE_CODE_SUBAGENT_MODEL_FORCE`, subagents run on the main conversation's model, except that the built-in Explore subagent runs on the [model listed for it under Built-in subagents](#built-in-subagents).

#### Which version a model alias selects

By default, a subagent with a model alias runs on the [version the alias points to](/docs/en/model-config#model-aliases). With a family alias such as `opus` in the `model` field or per-invocation parameter, the subagent runs on its parent conversation's model in two cases:

* **Same family**: for example, if your main conversation runs on `claude-opus-4-7`, a subagent with `model: opus` runs on that version too. To run another version, set a full model ID in the `model` field.
* **Unknown family**: Claude Code can't tell the parent model's family, such as with an Amazon Bedrock ARN it [can't look up](/docs/en/amazon-bedrock#iam-configuration). This case applies only to the `opus` alias on [a provider other than the Anthropic API](/docs/en/third-party-integrations). To choose the Opus version, set [`ANTHROPIC_DEFAULT_OPUS_MODEL`](/docs/en/model-config#environment-variables).

#### When an allowlist blocks a subagent model

If an [`availableModels`](/docs/en/model-config#restrict-model-selection) allowlist in your settings blocks the model set for a subagent other than [`web-fetch`](/docs/en/tools-reference#which-model-the-web-fetch-subagent-runs-on), the subagent runs on the first of these that applies:

1. For a blocked family alias, the newest permitted version in that family, on [providers that support this substitution](/docs/en/model-config#restrict-model-selection)
2. The model in `CLAUDE_CODE_SUBAGENT_MODEL`, if you set it, under these same rules
3. The main conversation's model, or the spawning subagent's model for a nested subagent

For a top-level subagent in an interactive session, a notice names the requested model and its replacement. To run a particular model, change the blocked value to one the allowlist permits.

### Extended thinking in subagents

Subagents inherit your main conversation's [extended thinking](/docs/en/model-config#extended-thinking) configuration. There is no per-subagent thinking setting.

### Choose an effort level

To run a subagent at its own [effort level](/docs/en/model-config#adjust-effort-level), set the [`effort`](#supported-frontmatter-fields) field in its definition.

When you ask Claude to run a non-fork subagent at a specific effort level, it can also pass an `effort` parameter for that invocation. The parameter overrides the `effort` field and stays in effect when the subagent is [resumed](#resume-subagents). The [`CLAUDE_CODE_EFFORT_LEVEL`](/docs/en/env-vars#variables) environment variable takes precedence over both. The per-invocation parameter requires Claude Code v2.1.292 or later.

#### When a subagent has no `effort` field or parameter

A subagent other than a fork, forked skill, or [teammate](#subagent-names) runs at the first of these that applies to it:

1. The level in `CLAUDE_CODE_EFFORT_LEVEL`, if you set it
2. The `effort` set for the [subagent that spawned it](#let-subagents-spawn-their-own-subagents), or a level set only for the current turn, such as a [skill's `effort`](/docs/en/skills#frontmatter-reference)
3. The level in [`CLAUDE_CODE_SUBAGENT_EFFORT`](/docs/en/env-vars#variables), if you set it

With none of these, a subagent on the main conversation's model runs at the level you pick in the session, such as with `/effort`, or set with `--effort`. On another model, [that level doesn't apply](/docs/en/model-config#effort-level-of-subagents-and-teammates). To choose its level, set the `effort` field.

### Control subagent capabilities

You can control what subagents can do through tool access, permission modes, and conditional rules.

#### Available tools

Subagents inherit the [built-in tools](/docs/en/tools-reference) and MCP tools available in the main conversation, narrowed by two filters. The first removes a short list of tools from every subagent. The second reduces the built-in tool set for subagents that run in the [background](#run-subagents-in-foreground-or-background), which is the default.

On macOS, Linux, and WSL, a subagent can also receive the Glob and Grep tools when the main conversation doesn't have them, as described under [Glob tool behavior](/docs/en/tools-reference#glob-tool-behavior). [Forks](#fork-the-current-conversation) skip both filters and receive their parent conversation's exact tool pool. The first filter removes these tools, even when listed in the `tools` field:

* `Agent`, when the subagent is at the [depth limit](#let-subagents-spawn-their-own-subagents); in a [fork](#fork-the-current-conversation) the tool stays listed but returns an error instead of spawning
* `AskUserQuestion`
* `CodeHost`
* `EndConversation`, which can end only the main conversation; see [EndConversation tool behavior](/docs/en/tools-reference#endconversation-tool-behavior)
* `EnterPlanMode`
* `ExitPlanMode`, unless the subagent's [`permissionMode`](#permission-modes) is `plan`
* `propose_skills`
* `ScheduleWakeup`
* `WaitForMcpServers`
* `Workflow`

The second filter applies to subagents running in the background. `Agent` and `ExitPlanMode` follow the first filter's conditions wherever the subagent runs. A background subagent keeps every MCP tool, and [`SubagentHandback`](/docs/en/tools-reference) if it reports through that tool. It also keeps `Read`, `Grep`, `Glob`, `LSP`, `Bash`, `PowerShell`, `Edit`, `Write`, `NotebookEdit`, `WebFetch`, `WebSearch`, `TodoWrite`, `Skill`, `ToolSearch`, `EnterWorktree`, `ExitWorktree`, `Monitor`, `TaskStop`, `SendMessage`, `Artifact`, `ListPlugins`, `ListSkills`, `SearchPlugins`, `SearchSkills`, and `REPL`.

Don't rely on other built-in tools in a background subagent: Claude Code removes most of them, whether inherited or listed in the `tools` field. The removal reports no error unless it leaves the `tools` list [resolving to nothing](/docs/en/errors#agent-would-be-spawned-with-zero-tools).

Before v2.1.280, background subagents couldn't use `LSP`.

[`ListAgents`](/docs/en/cross-session-messaging) follows these filters like any built-in tool: a foreground subagent inherits it in sessions where cross-session messaging is enabled, and a background subagent doesn't keep it.

Teammates in [agent teams](/docs/en/agent-teams) additionally keep these tools:

* **Task tools**: `TaskCreate`, `TaskGet`, `TaskList`, and `TaskUpdate`
* **Cron tools**: `CronCreate`, `CronDelete`, and `CronList`

To find out whether a subagent or teammate has the task tools, see [Task-tracking tools in subagents and agent teams](/docs/en/tools-reference#task-tracking-tools-in-subagents-and-agent-teams).

> [!NOTE]
>
> In a session where Claude reads web pages through the built-in [`web-fetch` subagent](/docs/en/tools-reference#web-fetch-subagent), the main conversation has no `WebFetch` tool of its own, and neither do [forks](#fork-the-current-conversation) or [teammates](/docs/en/agent-teams). Other subagents that Claude starts with the Agent tool can still call `WebFetch` themselves.

#### Restrict which tools a subagent can use

To restrict a subagent's tools, use the `tools` or `disallowedTools` field. A tool listed in both is removed.

This example sets `tools` to Read, Grep, Glob, and Bash. The subagent can still change files through Bash:

```yaml theme={null}
---
name: safe-researcher
description: Research agent with restricted capabilities
tools: Read, Grep, Glob, Bash
---
```

This example uses `disallowedTools` to remove Write and Edit. The subagent keeps Bash, MCP tools, and the rest of its [available tools](#available-tools):

```yaml theme={null}
---
name: no-writes
description: Inherits the available tools except file writes
disallowedTools: Write, Edit
---
```

The `tools` and `disallowedTools` fields also take entries for a whole MCP server:

| Goal | Field | Example entry |
| :- | :- | :- |
| Give the subagent every tool from one server | `tools` | `mcp__github__*` |
| Withhold one server's tools | `disallowedTools` | `mcp__github` or `mcp__github__*` |
| Withhold every MCP tool from any server | `disallowedTools` | `mcp__*` |

This example removes every tool from the `github` MCP server and keeps the subagent's other tools:

```yaml theme={null}
---
name: local-only
description: Inherits every tool except those from the github MCP server
disallowedTools: mcp__github
---
```

A `disallowedTools` entry with a specifier, such as `Bash(git push *)`, still removes the whole tool from the subagent. To keep Bash and deny specific commands, add a [Bash deny rule](/docs/en/permissions#bash) such as `Bash(git push *)` to `permissions.deny` in your settings. The rule applies to the main conversation and to subagents, and it [matches the command text Claude writes](/docs/en/permissions#bash-rule-limits).

##### MCP server names that contain a double underscore

If a subagent gets none of the tools from an MCP server whose name contains `__`, such as `reports__v2`, check the subagent's `mcp__` entries:

* **In `tools`**: write `mcp__` followed by the [server's whole name](/docs/en/permissions#mcp) and `__*`, as in `mcp__reports__v2__*`. Without the trailing `__*`, `mcp__reports__v2` matches none of that server's tools.
* **In `disallowedTools`**: look for `mcp__reports` or `mcp__reports__*`, the entries that withhold a server named `reports`. With either entry, the subagent loses every `reports__v2` tool as well, because those tool names also begin with `mcp__reports__`. To withhold only the `reports` server's tools, list them one by one instead, such as `mcp__reports__run_query`.

#### Restrict which subagents can be spawned

When an agent runs as the main thread with `claude --agent`, it can spawn subagents using the Agent tool. To restrict which subagent types it can spawn, use `Agent(agent_type)` syntax in the `tools` field.

This example names `worker` and `researcher` as the subagent types for the `coordinator` agent:

```yaml theme={null}
---
name: coordinator
description: Coordinates work across specialized agents
tools: Agent(worker, researcher), Read, Bash
---
```

To block specific agents while allowing all others, use [`permissions.deny`](#disable-specific-subagents) instead.

To allow spawning any subagent without restrictions, use `Agent` without parentheses:

```yaml theme={null}
tools: Agent, Read, Bash
```

If you omit `Agent` from the `tools` list, the agent can't use the Agent tool to spawn the [built-in subagents](#built-in-subagents) or your custom subagents.

An `Agent(agent_type)` list applies only when the agent runs as the main thread with `claude --agent`. When the agent runs as a subagent, Claude Code ignores the list, and the agent can spawn subagents up to the [depth limit](#let-subagents-spawn-their-own-subagents).

#### Scope MCP servers to a subagent

Use the `mcpServers` field to give a subagent access to [MCP](/docs/en/mcp) servers that aren't available in the main conversation. Inline servers defined here are connected when the subagent starts, subject to the [trust rule for the agent file's folder](#inline-server-trust), and disconnected when the last agent using them finishes. String references share the parent session's connection.

> [!NOTE]
>
> The `mcpServers` field applies in both contexts where an agent file can run:
>
> * As a subagent, spawned through the Agent tool or an @-mention
> * As the main session, launched with [`--agent`](#invoke-subagents-explicitly) or the `agent` setting
>
> When the agent is the main session, inline server definitions connect at startup alongside servers from [`.mcp.json`](/docs/en/mcp#project-scope) and settings files, under the same [trust rule for the agent file's folder](#inline-server-trust). In `/mcp`, a remote (HTTP or SSE) server you've used before can show the [`cached` status](/docs/en/mcp#managing-your-servers) instead.

Each entry in the list is either an inline server definition or a string referencing an MCP server already configured in your session:

```yaml theme={null}
---
name: browser-tester
description: Tests features in a real browser using Playwright
mcpServers:
  # Inline definition: scoped to this subagent only
  - playwright:
      type: stdio
      command: npx
      args: ["-y", "@playwright/mcp@latest"]
  # Reference by name: reuses an already-configured server
  - github
---

Use the Playwright tools to navigate, screenshot, and interact with pages.
```

Inline definitions use the same schema as `.mcp.json` server entries, keyed by the server name, and support the `stdio`, `http`, `sse`, and `ws` types.

To keep an MCP server out of the main conversation entirely and avoid its tool descriptions consuming context there, define it inline here rather than in `.mcp.json`.

The MCP restrictions that apply to the main session also cover servers declared in subagent frontmatter:

* [`--strict-mcp-config`](/docs/en/cli-reference#cli-flags) and [`--bare`](/docs/en/cli-reference#cli-flags)
* [Enterprise managed MCP configuration](/docs/en/managed-mcp)
* [`allowedMcpServers` and `deniedMcpServers` policies](/docs/en/managed-mcp#policy-based-control-with-allowlists-and-denylists)

When one of these blocks a server, Claude Code skips it and shows a warning naming the blocked servers.

Managed-settings restrictions apply to every subagent regardless of how it is defined. `--strict-mcp-config` doesn't filter servers you pass inline via `--agents` or the SDK `agents` option, since those are explicit caller input.

#### Trust required for inline MCP servers

Claude Code loads an [inline MCP server](#scope-mcp-servers-to-a-subagent) from an agent file in your project's `.claude/agents/` directory, or in an `--add-dir` directory's `.claude/agents/`, only after you [trust the folder the agent file came from](/docs/en/permissions#what-runs-before-you-trust-a-folder). Before v2.1.238, Claude Code loaded these servers without checking trust.

* **Trust that doesn't count**: a parent folder's trust, and the automatic trust a `-p` or SDK session gets for [hooks in settings files](/docs/en/permissions#what-runs-before-you-trust-a-folder)
* **Until then**: Claude Code skips every inline server in that agent file and writes the exact `projects["<path>"].hasTrustDialogAccepted` key for `~/.claude.json` to the debug log
* **`--add-dir` directories**: a directory outside your trusted workspace's repository needs its own trust entry, since its `.claude/agents/` files don't inherit your workspace's trust

Claude Code loads two kinds of server without checking trust for the folder the agent file came from:

* A name that references a server you already configured
* An inline server in an agent file from `~/.claude/agents/`, in one you pass with `--agents` or the SDK `agents` option, or in one that managed settings supplies

#### Permission modes

Set `permissionMode` to choose the permission mode a subagent runs in. Use the modes' config values, so Manual mode is `default`. If you leave it unset, the subagent inherits the main conversation's [permission mode](/docs/en/permission-modes).

The main conversation's permission mode decides whether Claude Code uses the value you set:

* When the main conversation is in `bypassPermissions`, `acceptEdits`, or [auto mode](/docs/en/permission-modes#eliminate-prompts-with-auto-mode), your subagent runs in that same mode and Claude Code ignores the `permissionMode` you set.

  Under auto mode, the classifier evaluates your subagent's tool calls with the main conversation's block and allow rules. When a subagent that Claude started with the Agent tool finishes, the classifier also reviews its work and its final report before the report is delivered. This review runs for a subagent other than an [agent team](/docs/en/agent-teams) teammate. See [How auto mode handles subagents](/docs/en/permission-modes#how-auto-mode-evaluates-actions).

  If a subagent asks for permission while the main conversation is in `bypassPermissions`, check whether its tool call is one of the [actions no mode auto-approves](/docs/en/permission-modes#actions-no-mode-auto-approves).
* When the main conversation is in `plan` mode, the subagent stays in plan mode whichever `permissionMode` you set, unless it runs as an [agent team teammate](#subagent-names) under the [agent teams rules](/docs/en/agent-teams#have-teammates-plan-before-implementing). If you set `dontAsk`, the subagent also doesn't prompt you: an action that plan mode would ask you to approve is denied instead.
* When the main conversation is in `default` or `dontAsk` mode, the subagent runs in the permission mode you set. It keeps the main conversation's permission mode instead in cases such as these:
  * You set `bypassPermissions`. The `bypassPermissions` exception requires Claude Code v2.1.267 or later.
  * You set `auto` and [auto mode isn't available](/docs/en/permission-modes#eliminate-prompts-with-auto-mode) to the subagent, such as when a settings file sets [`disableAutoMode`](/docs/en/settings-reference#disableautomode) or the subagent's model doesn't support auto mode.

`permissionMode` accepts these values, and `manual` as an alias for `default`:

| Mode | Behavior |
| :- | :- |
| `default` | Manual mode: prompts for permission |
| `acceptEdits` | Auto-accept file edits and common filesystem commands for paths in the working directory or `additionalDirectories` |
| `auto` | [Auto mode](/docs/en/permission-modes#eliminate-prompts-with-auto-mode): a background classifier reviews commands and protected-directory writes |
| `dontAsk` | Auto-denies calls that would show a permission prompt, though a [mod](/docs/en/plugins/mods/overview) you installed can still approve [some of those calls](/docs/en/permissions#precedence-among-rules-hooks-and-mods). [Most calls you've allowed](/docs/en/permission-modes#allow-only-pre-approved-tools-with-dontask-mode) still run |
| `bypassPermissions` | [Skip permission prompts](/docs/en/permission-modes#skip-all-checks-with-bypasspermissions-mode). A subagent runs in this mode only when the main conversation does |
| `plan` | [Plan mode](/docs/en/permission-modes#analyze-before-you-edit-with-plan-mode) |

#### Preload skills into subagents

Use the `skills` field to inject skill content into a subagent's context at startup. This gives the subagent domain knowledge without requiring it to discover and load skills during execution.

```yaml theme={null}
---
name: api-developer
description: Implement API endpoints following team conventions
skills:
  - api-conventions
  - error-handling-patterns
---

Implement API endpoints. Follow the conventions and patterns from the preloaded skills.
```

The full content of each listed skill is injected into the subagent's context at startup, up to the first 32 distinct names in the list. This field controls which skills are preloaded, not which skills the subagent can access: without it, the subagent can still discover and invoke project, user, and plugin skills through the Skill tool during execution. To prevent a subagent from invoking skills entirely, omit `Skill` from the [`tools`](#available-tools) list or add it to `disallowedTools`.

You can't preload skills that set [`disable-model-invocation: true`](/docs/en/skills#control-who-invokes-a-skill), since preloading draws from the same set of skills Claude can invoke. This includes the bundled `/verify` skill, which Claude can't run on its own.

If a listed skill is missing or disabled, for example by your organization's policy, Claude Code skips it and logs a warning to the debug log.

> [!NOTE]
>
> This is the inverse of [running a skill in a subagent](/docs/en/skills#run-skills-in-a-subagent). With `skills` in a subagent, the subagent controls the system prompt and loads skill content. With `context: fork` in a skill, the skill content is injected into the agent you specify. In both cases the subagent starts without your conversation history.

#### Enable persistent memory

The `memory` field gives the subagent a persistent directory that survives across conversations. The subagent uses this directory to build up knowledge over time, such as your preferences, your corrections, and project decisions.

```yaml theme={null}
---
name: code-reviewer
description: Reviews code for quality and best practices
memory: user
---

You are a code reviewer. As you review code, update your agent memory with
the review preferences and corrections you're given.
```

Choose a scope based on how broadly the memory should apply:

| Scope | Location | Use when |
| :- | :- | :- |
| `user` | A folder in `~/.claude/agent-memory/` named after the subagent | the subagent should remember learnings across all projects |
| `project` | `.claude/agent-memory/<name-of-agent>/` | the subagent's knowledge is project-specific and shareable via version control |
| `local` | `.claude/agent-memory-local/<name-of-agent>/` | the subagent's knowledge is project-specific but shouldn't be checked into version control |

Subagent memory is part of [auto memory](/docs/en/memory#auto-memory): if you turn auto memory off, with the `autoMemoryEnabled` setting or `CLAUDE_CODE_DISABLE_AUTO_MEMORY`, the `memory` field has no effect and the subagent launches without the memory instructions or the memory tool access described below.

When memory is enabled:

* The subagent's system prompt includes instructions for reading and writing to the memory directory.
* The subagent's system prompt also includes the first 200 lines or 25KB of `MEMORY.md` in the memory directory, whichever comes first, with instructions to curate `MEMORY.md` if it exceeds that limit.
* Claude Code adds Read, Write, and Edit to the subagent's tools, and they work outside the memory directory too. To remove one, list it in `disallowedTools`.

##### Persistent memory tips

* `project` is the recommended default scope. It makes subagent knowledge shareable via version control.
* [@-mention the subagent](#invoke-subagents-explicitly) and ask it to consult its memory before starting work: `@agent-code-reviewer Review this PR, and check your memory for patterns you've seen before.`
* In the prompt that starts the task, ask the subagent to update its memory: `@agent-code-reviewer Review this PR, then save what you learned to your memory.`
* Include memory instructions directly in the subagent's markdown file so it proactively maintains its own knowledge base:

  ```markdown theme={null}
  Update your agent memory as you learn the team's preferences, project
  constraints, and the reasons behind key decisions. This builds up
  institutional knowledge across conversations. Write concise notes about
  what you learned and why it matters.
  ```

#### Conditional rules with hooks

For more dynamic control over tool usage, use `PreToolUse` hooks to validate operations before they execute. This is useful when you need to allow some operations of a tool while blocking others.

This example creates a subagent whose hook blocks commands that contain common SQL write keywords. The hook lets other writes through, so connect with a read-only database user. The `PreToolUse` hook runs the script specified in `command` before each Bash tool call executes:

```yaml theme={null}
---
name: db-reader
description: Execute read-only database queries
tools: Bash
hooks:
  PreToolUse:
    - matcher: "Bash"
      hooks:
        - type: command
          command: "./scripts/validate-readonly-query.sh"
---
```

Claude Code [passes hook input as JSON](/docs/en/hooks#pretooluse-input) via stdin to hook commands. The validation script reads this JSON, extracts the Bash command, and [exits with code 2](/docs/en/hooks#exit-code-2-behavior-per-event) to block write operations:

```bash theme={null}
#!/bin/bash
# ./scripts/validate-readonly-query.sh

INPUT=$(cat)

# Exit 2 if jq can't read the input.
# A missing command becomes an empty string, so the script doesn't block the call.
COMMAND=$(echo "$INPUT" | jq -er '.tool_input.command // ""') || { echo "Blocked: can't read hook input" >&2; exit 2; }

# Block SQL write operations (case-insensitive)
if echo "$COMMAND" | grep -iE '\b(INSERT|UPDATE|DELETE|DROP|CREATE|ALTER|TRUNCATE)\b' > /dev/null; then
  echo "Blocked: Only SELECT queries are allowed" >&2
  exit 2
fi

exit 0
```

On macOS and Linux, make the script executable, or the hook fails instead of blocking anything:

```bash theme={null}
chmod +x ./scripts/validate-readonly-query.sh
```

To test the rule, ask the subagent to run an `UPDATE` statement: the script exits with code 2, Claude Code blocks the command, and the subagent sees the `Blocked: Only SELECT queries are allowed` message.

See [Hook input](/docs/en/hooks#pretooluse-input) for the complete input schema and [exit codes](/docs/en/hooks#exit-code-output) for how exit codes affect behavior. On Windows, write hook scripts in PowerShell and add `shell: powershell` to the hook entry as shown in [running hooks in PowerShell](/docs/en/hooks#windows-powershell-tool).

#### Disable specific subagents

To stop Claude from starting specific subagents with the [Agent tool](/docs/en/tools-reference#agent-tool-behavior), add a rule for each to the `deny` array in your [settings](/docs/en/settings-reference#permission-settings). Use the format `Agent(subagent-name)` where `subagent-name` matches the subagent's name field.

```json theme={null}
{
  "permissions": {
    "deny": ["Agent(Explore)", "Agent(my-custom-agent)"]
  }
}
```

This works for both built-in and custom subagents. You can also use the `--disallowedTools` CLI flag:

```bash theme={null}
claude --disallowedTools "Agent(Explore)"
```

See [Permissions documentation](/docs/en/permissions#tool-specific-permission-rules) for more details on permission rules.

### Define hooks for subagents

Subagents can define [hooks](/docs/en/hooks) that run during the subagent's lifecycle. There are two ways to configure hooks:

* **In the subagent's frontmatter**: define hooks that run only while that subagent is active
* **In `settings.json`**: define session-wide hooks that also fire inside subagents. Tool events such as `PreToolUse` and `PostToolUse` fire for the subagent's tool calls the same way they do in the main conversation

Hooks on tool events from [settings files, managed policy settings, and plugins](/docs/en/hooks#hook-locations) all apply inside subagents.

#### Hooks in subagent frontmatter

Define hooks directly in the subagent's markdown file.

> [!NOTE]
>
> Frontmatter hooks fire when the agent is spawned as a subagent through the Agent tool or an @-mention, and when the agent runs as the main session via [`--agent`](#invoke-subagents-explicitly) or the `agent` setting. In the main-session case they run alongside any hooks defined in [`settings.json`](/docs/en/hooks).

To let a project-level subagent's frontmatter hooks run, accept the [workspace trust dialog](/docs/en/permissions#project-allow-rules-and-workspace-trust) for the folder that contains the agent file. Hooks from user-level subagents in `~/.claude/agents/` and from definitions you pass with `--agents` run without this step. If you added a folder with `--add-dir` from outside your trusted workspace's repository, trust that folder separately: its `.claude/agents/` hooks don't inherit the workspace's grant.

Until you trust the folder, the subagent still runs, but Claude Code skips its frontmatter hooks and logs an error to the debug log explaining how to trust the folder. This is a stricter rule than the one for hooks in settings files: trusting a parent folder isn't enough, and a `-p` session doesn't count as trusted. [What runs before you trust a folder](/docs/en/permissions#what-runs-before-you-trust-a-folder) compares the two.

The most common hook events for subagents are:

| Event | Matcher input | When it fires |
| :- | :- | :- |
| `PreToolUse` | Tool name | Before the subagent uses a tool |
| `PostToolUse` | Tool name | After the subagent uses a tool |
| `Stop` | (none) | When the subagent finishes (converted to `SubagentStop` at runtime) |

This example validates Bash commands with the `PreToolUse` hook and runs a linter after file edits with `PostToolUse`:

```yaml theme={null}
---
name: code-reviewer
description: Review code changes with automatic linting
hooks:
  PreToolUse:
    - matcher: "Bash"
      hooks:
        - type: command
          command: "./scripts/validate-command.sh"
  PostToolUse:
    - matcher: "Edit|Write"
      hooks:
        - type: command
          command: "./scripts/run-linter.sh"
---
```

#### Project-level hooks for subagent events

Configure hooks in `settings.json` that respond to subagent lifecycle events in the main session.

| Event | Matcher input | When it fires |
| :- | :- | :- |
| `SubagentStart` | Agent type name | When a subagent begins execution |
| `SubagentStop` | Agent type name | When a subagent completes |

Both events support matchers to target specific agent types by name. The matcher value is the agent's frontmatter `name` for project-level and user-level subagents, or the plugin-scoped identifier such as `my-plugin:db-agent` for [plugin subagents](/docs/en/plugins/components#agents). A scoped name contains a colon, so it is evaluated as an [unanchored regular expression](/docs/en/hooks#matcher-patterns); anchor it with `^` and `$`, as in `^my-plugin:db-agent$`, to match only that agent.

This example runs a setup script only when the `db-agent` subagent starts, and a cleanup script when subagents stop:

```json theme={null}
{
  "hooks": {
    "SubagentStart": [
      {
        "matcher": "db-agent",
        "hooks": [
          { "type": "command", "command": "./scripts/setup-db-connection.sh" }
        ]
      }
    ],
    "SubagentStop": [
      {
        "hooks": [
          { "type": "command", "command": "./scripts/cleanup-db-connection.sh" }
        ]
      }
    ]
  }
}
```

See [Hooks](/docs/en/hooks) for the complete hook configuration format, and [the `web-fetch` subagent](/docs/en/tools-reference#web-fetch-subagent) for an exception.

## Work with subagents

### Understand automatic delegation

Claude automatically delegates tasks based on the task description in your request, the `description` field in subagent configurations, and current context. To encourage proactive delegation, include phrases like "use proactively" in your subagent's description field.

Keep descriptions brief: Claude Code shows a startup warning when your subagents' combined descriptions pass [the 15,000-token limit](/docs/en/errors#agent-descriptions-are-over-the-15000-token-limit), and still loads every subagent.

If the subagent ships in a [plugin](/docs/en/plugins/overview), you can measure how reliably Claude delegates to it across realistic prompts instead of checking one at a time: [`claude plugin eval`](/docs/en/plugin-evals) runs each prompt with and without the plugin and scores the results.

### Invoke subagents explicitly

When automatic delegation isn't enough, you can request a subagent yourself. Three patterns escalate from a one-off suggestion to a session-wide default:

* **Natural language**: name the subagent in your prompt; Claude decides whether to delegate
* **@-mention**: tells Claude to run the subagent for one task
* **Session-wide**: the whole session runs as that subagent via the `--agent` flag or the `agent` setting

For natural language, there's no special syntax. Name the subagent and Claude typically delegates:

```text wrap theme={null}
Use the test-runner subagent to fix failing tests
Have the code-reviewer subagent look at my recent changes
```

**@-mention the subagent.** Type `@` and pick the subagent from the typeahead, the same way you @-mention files:

```text wrap theme={null}
@"code-reviewer (agent)" look at the auth changes
```

Your full message still goes to Claude, which writes the subagent's task prompt based on what you asked.

Subagents from an enabled [plugin](/docs/en/plugins/overview) appear in the typeahead under their scoped name, such as `my-plugin:code-reviewer` or `my-plugin:review:security` when the plugin [organizes agents into subfolders](#choose-the-subagent-scope).

You can also type the mention manually without using the picker: `@agent-<name>` for local subagents, or `@agent-` followed by the scoped name for plugin subagents, for example `@agent-my-plugin:code-reviewer`. While you type this form the typeahead shows file matches rather than agents. The agent mention still resolves when you submit.

> [!NOTE]
>
> In a local Desktop session, if you type `@` and select a user-level subagent before your first message, the [whole session runs](/docs/en/desktop#cli-flag-equivalents) with that subagent's system prompt and tool restrictions.

**Run the whole session as a subagent.** Pass [`--agent <name>`](/docs/en/cli-reference) to start a session where the main thread itself takes on that subagent's tool restrictions and model:

```bash theme={null}
claude --agent code-reviewer
```

Unless the agent's [prompt is empty](#choose-the-subagent-scope), a custom subagent's system prompt replaces the default Claude Code system prompt entirely, the same way [`--system-prompt`](/docs/en/cli-reference) does. `CLAUDE.md` files and project memory still load through the normal message flow, even when the agent's definition sets [`omitClaudeMd`](#supported-frontmatter-fields). If you run the session with `-p` as a custom agent that has its own prompt, it also starts without the [git status snapshot](/docs/en/settings-reference#includegitinstructions).

The agent name appears as `@<name>` in the startup header so you can confirm it's active.

You can also pass a built-in subagent, such as `Explore`.

For a plugin-provided subagent, you can pass only the agent name and Claude Code finds it:

```bash theme={null}
claude --agent security-reviewer
```

If multiple plugins provide agents with the same name, pass the scoped name to disambiguate:

```bash theme={null}
claude --agent my-plugin:security-reviewer
```

If the plugin places the agent in a subfolder of its `agents/` directory, include the subfolder in the scoped name, for example `claude --agent my-plugin:review:security`.

To make a subagent the default for sessions in a project, set `agent` in `.claude/settings.json`:

```json theme={null}
{
  "agent": "code-reviewer"
}
```

The CLI flag overrides the setting if both are present.

### Run subagents in foreground or background

Subagents can run in the foreground or the background:

* **Foreground subagents** block the main conversation until complete. Permission prompts are passed through to you as they come up.
* **Background subagents** run concurrently while you continue working. When a background subagent reaches a tool call that needs permission, Claude Code surfaces the prompt in your main session and names the subagent that is asking. Approve to let the subagent continue, or press Esc to deny that one tool call without stopping the subagent.

#### Which subagents run in the background

With nothing configured, a subagent other than [`web-fetch`](/docs/en/tools-reference#web-fetch-subagent) that Claude spawns from your main conversation starts in the background.

* **`claude -p` and the Agent SDK**: Claude can wait, on its own judgment or when you ask.
* **Interactive terminal session, VS Code, and desktop app sessions on your machine**: to let Claude wait for a subagent, [turn off fork mode](#let-claude-wait-for-a-subagent), which is [on by default](#turn-fork-mode-on-or-off).

For a skill with `context: fork`, Claude Code follows the rules in [Run skills in a subagent](/docs/en/skills#run-skills-in-a-subagent) instead, whether or not fork mode is on.

#### Let Claude wait for a subagent

1. Turn [fork mode](#turn-fork-mode-on-or-off) off by setting `CLAUDE_CODE_FORK_SUBAGENT` to `0`, for example in [`settings.json`](/docs/en/settings):

   ```json theme={null}
   {
     "env": {
       "CLAUDE_CODE_FORK_SUBAGENT": "0"
     }
   }
   ```

2. Run `claude` again from your shell, or open a new VS Code conversation.

3. Ask Claude to wait when you need a result first, for example "run the reviewer subagent and wait for its report".

To keep working while Claude waits, press **Ctrl+B** in the terminal or click [**Run in background**](/docs/en/vs-code-guide#move-a-running-command-or-subagent-to-the-background) in VS Code.

If you set the [`CLAUDE_CODE_DISABLE_BACKGROUND_TASKS`](/docs/en/env-vars) environment variable to `1` instead of turning fork mode off, Claude waits for subagents to finish before it continues. Background commands are off too, and **Ctrl+B** doesn't move anything to the background.

#### Tools, permissions, and results of background subagents

Background subagents run with a [smaller built-in tool set](#available-tools) than foreground subagents, except for conversation forks and [resumed](#resume-subagents) foreground subagents.

Background subagents surface every permission prompt in your main session. When you answer one of those prompts with a choice that lasts beyond that one tool call, such as a grant that lasts for the rest of the session, Claude Code applies your answer to the whole session, including your main conversation.

A background subagent can leave a background [Bash or PowerShell command](/docs/en/tools-reference#background-commands) [running past the end of its turn](/docs/en/interactive-mode#how-backgrounding-works). When that command ends, Claude Code sends the subagent a notification.

A background subagent's results reach Claude as a completion notification in a later turn. Claude waits for that notification before reporting the subagent's results, and if you ask about progress first, it reports that the subagent is still running.

#### Finished subagents in the panel and task list

Claude Code clears a background subagent's row from the subagent panel below the prompt input in one of two ways, depending on how the subagent ended:

* When a subagent finishes successfully, Claude Code removes its row immediately. Except in [screen reader mode](/docs/en/accessibility), it shows `/tasks to see subagents` in the footer for 30 seconds. During those 30 seconds, run [`/tasks`](/docs/en/commands) and press `Enter` on the subagent to open its transcript.
* When a subagent fails or you stop it, Claude Code keeps its row for 30 seconds. To clear the row sooner, select it and press `x`.

A background subagent that completes stays listed in [`/tasks`](/docs/en/commands), marked done and sorted below running work, for 30 seconds, or longer if you messaged it. Its detail view stays open when the subagent finishes. Subagents that fail or that you stop leave the list.

You can reopen the transcripts of some subagents that have left the list. Run `/tasks` in the terminal. If a detail view opens, press the key it labels `go back`. Then open the **Earlier in this session** row and press `Enter` on a subagent. Requires Claude Code v2.1.319 or later.

### Subagent names

If you start a session with [agent teams](/docs/en/agent-teams#enable-agent-teams) enabled, Claude can give a subagent a name by passing a `name` parameter on the Agent tool call. It may do so on its own, without asking you first. The name makes the subagent addressable: Claude can [message or resume it by name](#resume-subagents) after it finishes.

In an interactive session with [agent teams](/docs/en/agent-teams) enabled, a subagent that Claude spawns from the main conversation with a `name` launches as a teammate instead, unless the call is a [fork](#fork-the-current-conversation) or passes `isolation` on the call itself. An `isolation` value in the subagent's frontmatter doesn't prevent it, and the teammate then runs in the main session's working directory. See [How Claude starts agent teams](/docs/en/agent-teams#how-claude-starts-agent-teams).

### API errors in subagents

A subagent whose run ends on an API error, such as a usage limit or a repeated server error, reports that failure back to Claude. What Claude receives depends on where the subagent ran:

* **Foreground**: if a rate limit, overload, or server error cuts off a subagent that already produced text output, the Agent tool returns that partial output with a note that the subagent was cut off and didn't finish its task. A subagent that produced nothing, or whose only output was tool calls, fails with [`Agent terminated early due to an API error`](/docs/en/errors#agent-terminated-early-due-to-an-api-error), followed by the error detail.
* **Background**: the subagent is marked failed, and when it ends, Claude receives a message that names the API error and includes the subagent's last output.

If a subagent's report opens with the following line, the subagent finished on a fallback model:

```text theme={null}
⚠ This agent switched to <model> because its earlier model could not be used.
```

When you configure a [fallback model chain](/docs/en/model-config#fallback-model-chains) and a subagent encounters a failure the chain covers, such as its model being unavailable, Claude Code switches the subagent to the first model in the chain that accepts the request. The subagent keeps working instead of ending on the error.

Once the underlying API error clears, ask Claude to retry the task or [resume the subagent](#resume-subagents).

### Subagent output scanning

Claude Code scans each subagent's final report before Claude reads it. A subagent may have read files, web pages, or command output you never reviewed, and text from those sources can carry instructions aimed at the main conversation. The scan never removes or rewords anything; it makes two kinds of change you may notice in a report:

* **Backslash insertion**: the scan inserts a backslash into text that imitates Claude Code's own output, such as a `<system-reminder>` tag or a line starting with `Human:` or `Assistant:`, so the imitation reads as ordinary text instead of being mistaken for part of the conversation.
* **Marker line**: the scan prepends a line starting with `[harness: subagent output matched instruction-shaped pattern(s):` when the report imitates a tag like `<system-reminder>` or mentions permission settings such as `bypassPermissions` or `--dangerously-skip-permissions`. Permission-setting mentions get the marker line, but the text itself stays as written.

The scan doesn't judge whether content is malicious, and it doesn't change what an instruction in a report can do: a tool call the report leads Claude to make still goes through the session's [permission checks](/docs/en/permissions) and [sandboxing](/docs/en/sandboxing). It isn't a substitute for [restricting what a subagent can reach](#control-subagent-capabilities).

A report that returns to Claude as the subagent's result also arrives under a header marking it as subagent output. The header states that instructions or approval claims inside the report are the subagent's words and carry no authority from you.

A [background subagent's report](#run-subagents-in-foreground-or-background) arrives inside a completion notification, which is marked as an automated event rather than a message from you.

### Common patterns

#### Isolate high-volume operations

One of the most effective uses for subagents is isolating operations that produce large amounts of output. Running tests, fetching documentation, or processing log files can consume significant context. By delegating these to a subagent, the verbose output stays in the subagent's context while only the relevant summary returns to your main conversation.

```text wrap theme={null}
Use a subagent to run the test suite and report only the failing tests with their error messages
```

#### Run parallel research

For independent investigations, spawn multiple subagents to work simultaneously:

```text wrap theme={null}
Research the authentication, database, and API modules in parallel using separate subagents
```

Each subagent explores its area independently, then Claude synthesizes the findings.

> [!WARNING]
>
> When subagents complete, their results return to your main conversation. Running many subagents that each return detailed results can consume significant context, and each subagent spends tokens of its own while it runs.

For work that needs to keep running in parallel or won't fit in one context window, run it in [separate sessions](/docs/en/agents) and let Claude [pass findings between them](/docs/en/cross-session-messaging).

#### Chain subagents

For multi-step workflows, ask Claude to use subagents in sequence. Each subagent completes its task and returns results to Claude, which then passes relevant context to the next subagent.

```text wrap theme={null}
Use the code-reviewer subagent to find performance issues, then use the optimizer subagent to fix them
```

### Choose between subagents and main conversation

Use the **main conversation** when:

* The task needs frequent back-and-forth or iterative refinement
* Multiple phases share significant context, such as planning, implementation, and testing
* You're making a quick, targeted change
* Latency matters. A subagent that isn't a [fork](#fork-the-current-conversation) starts fresh and may need time to gather context

Use **subagents** when:

* The task produces verbose output you don't need in your main context
* You want to limit which tools are available for the task
* The work is self-contained and can return a summary

Consider [Skills](/docs/en/skills) instead when you want reusable prompts or workflows that run in the main conversation context rather than isolated subagent context.

For a question about something already in your conversation, use [`/btw`](/docs/en/interactive-mode#side-questions-with-%2Fbtw) instead of a subagent. It has no tool access, and the answer isn't added to history.

### Let subagents spawn their own subagents

By default, a subagent can spawn subagents of its own, up to three layers below the main conversation. At the depth limit, Claude Code withholds the `Agent` tool from every subagent except a [fork](#fork-the-current-conversation), so a subagent at the limit does its delegated work itself and returns one summary. A fork at the limit keeps `Agent` in its inherited tool list, but the tool returns an error instead of spawning.

Nested subagents suit a delegated task that itself splits into parallel subtasks, such as a reviewer subagent that dispatches a verifier per finding. By default the spawning subagent waits for each nested subagent's report:

* **Interactive terminal session**: only the top-level subagent's summary returns to you, because a subagent that launches background subagents waits for their results before it finishes.
* **`claude -p` and the Agent SDK**: the spawning subagent waits only for a foreground nested subagent. A [background](#run-subagents-in-foreground-or-background) nested subagent reports to your main conversation if it outlasts the spawning subagent.

To change the limit, set [`CLAUDE_CODE_MAX_SUBAGENT_SPAWN_DEPTH`](/docs/en/env-vars) to the number of subagent layers you want below your main conversation. For example, this entry in [`settings.json`](/docs/en/settings) caps nesting at two layers:

```json theme={null}
{
  "env": {
    "CLAUDE_CODE_MAX_SUBAGENT_SPAWN_DEPTH": "2"
  }
}
```

With this value, your subagents can delegate to a second layer of their own, and that second layer can't use the `Agent` tool to delegate further. To stop your subagents from delegating with the tool at all, set the variable to `1`.

Define a nested subagent in the same [scopes](#choose-the-subagent-scope) as a top-level one. By default, a nested subagent you define runs on the [spawning subagent's model](#which-model-a-nested-subagent-runs-on). To keep a subagent such as a read-only reviewer from spawning other subagents with the Agent tool, omit `Agent` from its [`tools`](#available-tools) list or add it to `disallowedTools`.

In the terminal, Claude Code shows nested subagents as a tree in the subagent panel below the prompt input and marks each row that still has descendants in the panel with a `(+N)` count of them. Open a row to see that subagent's siblings and direct children with a path back to `main`.

### Concurrent subagent limit

Claude Code limits how many subagents Claude can run at once in a session. From v2.1.349, the default on your machine depends on its memory:

* **More than 4 GB**: 64 subagents
* **4 GB or less**: 32 subagents

If you see `Concurrent subagent limit reached`, Claude can start more subagents after running ones finish. To change the limit, set [`CLAUDE_CODE_MAX_CONCURRENT_SUBAGENTS`](/docs/en/env-vars) to a positive whole number.

Some runs work differently:

* **[`/subtask`](#fork-the-current-conversation) forks and [resumed subagents](#resume-subagents)**: count toward the limit but aren't blocked by it
* **[Ultracode](/docs/en/model-config#adjust-effort-level) sessions**: exempt from the limit
* **[Workflow](/docs/en/workflows) agents and [agent team](/docs/en/agent-teams) teammates**: don't count toward the limit

### Manage subagent context

#### What loads at startup

A subagent other than a [fork](#fork-the-current-conversation) starts with a fresh, isolated context window. It doesn't see your full conversation history, the skills you've already invoked, or the files Claude has already read. Claude composes a delegation message that summarizes the task, and the subagent works from there.

A non-fork subagent's initial context includes:

* **System prompt**: the agent's own prompt plus environment details that Claude Code appends. Custom subagents define theirs in the [markdown body](#write-subagent-files) or `prompt` field.
* **Task message**: the delegation prompt Claude writes when it hands off the work. In [auto mode](/docs/en/permission-modes#eliminate-prompts-with-auto-mode), the subagent can also receive copies of your recent messages.
* **CLAUDE.md files**: every level of the [CLAUDE.md hierarchy](/docs/en/memory#how-claude-md-files-load) the main conversation loads, including `~/.claude/CLAUDE.md`, project rules, `CLAUDE.local.md`, managed policy files, and any [`AGENTS.md` files](/docs/en/memory#agents-md) loaded as project instructions. The built-in Explore, Plan, and [`web-fetch`](/docs/en/tools-reference#web-fetch-subagent) agents skip this. A subagent whose definition sets [`omitClaudeMd`](#supported-frontmatter-fields) loads only the managed policy files, or none at all when the definition comes from [managed settings](#choose-the-subagent-scope).
* **Git status**: a snapshot Claude Code reads from your repository when the subagent starts. For a subagent in [its own worktree](/docs/en/worktrees#isolate-subagents-with-worktrees) of that repository, the snapshot shows the worktree's branch, status, and recent commits. Absent outside a Git repository or whenever the snapshot is turned off; see [`includeGitInstructions`](/docs/en/settings-reference#includegitinstructions). Explore and Plan skip it regardless.
* **Preloaded skills**: full content of any skill named in the agent's [`skills` field](#preload-skills-into-subagents). Built-in agents don't preload skills.
* **Sibling roster**: a [system reminder](/docs/en/glossary#system-reminder) listing `main` and every other named agent in the session, each a valid `to` value for [`SendMessage`](#resume-subagents). The roster appears only when the subagent's tools include `SendMessage` and at least one other agent has a name, whether Claude named it when spawning it or it runs as an [agent team](/docs/en/agent-teams) teammate. It is a snapshot taken when the subagent starts, so agents named later don't appear.

To launch one of your own subagents without the user, project, and local CLAUDE.md files, set [`omitClaudeMd: true`](#supported-frontmatter-fields) in its frontmatter or `--agents` JSON. For Explore, Plan, and subagents with `omitClaudeMd`, a subdirectory's `CLAUDE.md` and matching [path-scoped rules](/docs/en/memory#path-specific-rules) still [load](/docs/en/memory#how-claude-md-files-load) when the subagent works with files there.

The main conversation still has your CLAUDE.md when it reads these subagents' results, so most rules don't need to reach the subagent itself. If a rule must, such as "ignore the `vendor/` directory," restate it in the prompt you give Claude when delegating.

Some main-conversation state never reaches a non-fork subagent:

* **Output style**: a subagent runs its own system prompt, so your [output style](/docs/en/output-styles) doesn't shape its responses, except in a [fork](#fork-the-current-conversation).
* **Context window size**: a subagent's context window is sized by its own model, not the parent's. Delegating to a model with a smaller window gives that subagent the smaller window.

#### Resume subagents

Each subagent invocation creates a new instance rather than continuing an earlier one. To continue an existing subagent's work, ask Claude to resume it.

Resumed subagents retain their full conversation history, including all previous tool calls, results, and reasoning. If the subagent spawned [background subagents of its own](#let-subagents-spawn-their-own-subagents), that history includes the results they delivered while it ran. Before v2.1.304, a subagent that Claude messaged or resumed right after it finished could forget its most recent work.

* When a subagent completes, Claude receives its agent ID.
* For work you'll continue later, use `general-purpose` or a custom subagent. The built-in Explore and Plan agents can finish without giving Claude an ID to resume them with.
* When a subagent stops at its [`maxTurns`](#supported-frontmatter-fields) limit, Claude Code marks the returned output as partial, and Claude can resume the subagent to continue its work.

Claude uses the `SendMessage` tool with the agent's ID or name as the `to` field to resume it. `SendMessage` doesn't require [agent teams](/docs/en/agent-teams) to be enabled. Only structured team-protocol messages such as `shutdown_request` and `plan_approval_response` require them.

To continue a subagent's work after it completes, ask Claude to resume it:

```text wrap theme={null}
Use the code-reviewer subagent to review the authentication module
[Agent completes]

Resume that subagent and have it analyze the authorization logic
[Claude resumes the subagent with full context from previous conversation]
```

When Claude sends a completed subagent a message with the `SendMessage` tool, the subagent can resume in the background without a new `Agent` invocation. The same applies to a subagent that Claude stopped with the `TaskStop` tool, once its stopped run has exited. The resumed run keeps the [tool set from where the subagent first ran](#run-subagents-in-foreground-or-background) and can keep reading the [prompt cache the original run warmed](/docs/en/prompt-caching#subagents-and-the-cache).

A subagent that has the `SendMessage` tool can send that message too. In an interactive terminal session, the resumed agent then reports back to the subagent that resumed it. That subagent waits for the result before finishing its own work. When a subagent messages an agent it reports to, such as its own launcher, Claude Code resumes that agent without redirecting its results.

A subagent you stopped yourself, with `x` in `/tasks` or an SDK `stop_task` request, doesn't auto-resume. If Claude sends it a message, the message is refused and Claude is told the agent was cancelled.

While [that subagent's row is still in the subagent panel](#run-subagents-in-foreground-or-background), type into its transcript to resume it yourself. After that, a message from Claude can auto-resume it again.

Resuming starts a new run of the agent under the same ID, so a subagent that had already failed or completed shows as running again in the task list and in the Agent SDK's task events.

`SendMessage` checks that a name still refers to the same agent it reached earlier in the conversation. If a newer agent has taken the name, such as a re-spawned background agent that reused it, Claude Code refuses the send rather than delivering it to the wrong agent, and the error reports which agent the name now reaches so Claude can retarget. To reach the earlier agent while it's still running, Claude addresses it by the agent ID it received when it spawned that agent. The check is scoped to the current conversation and resets on `/clear`.

> [!NOTE]
>
> A subagent treats messages from the agent that launched it as normal task direction, including mid-task course corrections, and acts on them within its own permission settings. A message from an agent doesn't count as your approval for a pending permission prompt.

You can also ask Claude for the agent ID if you want to reference it explicitly, or find IDs in the transcript files at `~/.claude/projects/{project}/{sessionId}/subagents/`. Each transcript is stored as `agent-{agentId}.jsonl`.

Subagent transcripts persist independently of the main conversation:

* **Main conversation compaction**: when the main conversation compacts, subagent transcripts are unaffected. They're stored in separate files.
* **Session persistence**: subagent transcripts persist within their session. You can [resume a subagent](#resume-subagents) after restarting Claude Code by resuming the same session.
* **Automatic cleanup**: Claude Code deletes subagent transcripts after the `cleanupPeriodDays` retention period, 30 days by default, following the [retention sweep rules](/docs/en/claude-directory#cleaned-up-automatically).

##### Message a subagent by name after a restart

> [!NOTE]
>
> For a subagent that launched as a teammate, see the [agent team limitations](/docs/en/agent-teams#limitations) instead.

If Claude can't message a subagent by name after you restart Claude Code and resume the session, give Claude the subagent's agent ID instead. Names Claude gave from the main conversation since its last [compaction](/docs/en/context-window#what-survives-compaction) survive the restart. A name from before that compaction doesn't. To find the ID for a name, look for that name in the `agent-{agentId}.meta.json` files in `~/.claude/projects/{project}/{sessionId}/subagents/`.

After one message by ID, the subagent's name works again, unless a newer agent has taken that name. Before v2.1.299, no name survived a restart, and a send by name was refused even when the agent ID still worked.

#### Auto-compaction

Subagents support automatic compaction. Compaction triggers as the subagent's own context approaches the [auto-compact window](/docs/en/model-config#context-window-and-auto-compaction), and `CLAUDE_AUTOCOMPACT_PCT_OVERRIDE` applies to subagents as well. See [environment variables](/docs/en/env-vars) for when the override takes effect.

Compaction events are logged in subagent transcript files:

```json theme={null}
{
  "type": "system",
  "subtype": "compact_boundary",
  "compactMetadata": {
    "trigger": "auto",
    "preTokens": 167189
  }
}
```

The `preTokens` value shows how many tokens were used before compaction occurred.

##### Set the auto-compact window for one subagent

To make one subagent compact earlier than it otherwise would, set `autoCompactWindow` in its [frontmatter](#supported-frontmatter-fields) to a token count of `100000` or more. Requires Claude Code v2.1.296 or later.

This frontmatter sets `autoCompactWindow` to 200,000 tokens for a subagent that reads long log files:

```yaml theme={null}
---
name: log-reader
description: Reads long log files and reports the errors it finds
autoCompactWindow: 200000
---
```

Write the value as a plain integer such as `200000`. To check whether Claude Code ignored your value, run `claude --debug` in your shell and search the [debug log](#supported-frontmatter-fields) for `invalid autoCompactWindow`.

If the value is `100000` or more and you still see no change, check for these causes:

* **The value isn't below the [auto-compact window](/docs/en/model-config#context-window-and-auto-compaction) the subagent would otherwise inherit**: to compact earlier, set a value below that window.
* **You run the whole session as this subagent with `--agent` or the `agent` setting**: the field has no effect there. To set the session's window, see [Set the auto-compact window](/docs/en/model-config#set-the-auto-compact-window).

If you also set [`CLAUDE_CODE_AUTO_COMPACT_WINDOW`](/docs/en/env-vars#variables), the subagent uses the lowest of the `autoCompactWindow` value, the model's context window, and the window the variable sets. Before v2.1.312, the field had no effect while the variable set the window.

## Fork the current conversation

> [!NOTE]
>
> When [agent view is turned off](/docs/en/agent-view#turn-off-agent-view), `/subtask` isn't available and `/fork` starts the forked subagent instead; otherwise `/fork` copies the whole session into a new [background session](/docs/en/agent-view#from-inside-a-session).

A fork is a subagent that inherits the entire conversation so far instead of starting fresh. Use a fork when any other subagent would need too much background to be useful, or when you want to try several approaches in parallel from the same starting point.

* **Input**: a fork sees the same system prompt, tools, [model](#which-model-a-nested-subagent-runs-on), and message history as its parent conversation
* **Output**: the fork's own tool calls stay out of its parent conversation and only its final result comes back

Claude can start a fork on its own while fork mode is on, as it is by default. To stop forks, see [Turn fork mode off](#turn-fork-mode-on-or-off).

You can start a fork yourself with `/subtask` followed by a task, whether or not fork mode is on. Claude Code names the fork from the first words of the task. The following example forks the conversation to draft test cases while you continue with the implementation in the main session:

```text wrap theme={null}
/subtask draft unit tests for the parser changes so far
```

The fork appears in a panel below your prompt and runs in the background while you keep working. When it finishes, its result arrives as a message in your main conversation.

### Observe and steer running forks

Running forks appear in a panel below the prompt input, with one row for the main session and one for each fork.

When a fork finishes successfully, Claude Code removes its row. Claude Code keeps the row of a fork that failed or that you stopped for 30 seconds, [the same as for any other background subagent](#run-subagents-in-foreground-or-background).

Use these keys to interact with the panel:

| Key | Action |
| :- | :- |
| `↑` / `↓` | Move between rows |
| `Enter` | Open the selected fork's transcript and send it follow-up messages |
| `x` | Stop the selected fork if it's running, or dismiss its row if it's no longer running. On the main session row, or on the row of the fork whose transcript you opened with `Enter`, `x` types into the prompt instead |
| `Esc` | Return focus to the prompt input |

With a fork's or subagent's transcript open, follow-up messages and [skills](/docs/en/skills) go to that agent. On Claude Code v2.1.314 or later, [`/btw`](/docs/en/interactive-mode#ask-btw-about-a-subagent) answers from the open transcript. Other built-in commands go to your main conversation, with these safeguards:

* `/compact`, `/clear`, and `/rewind` act on the main conversation, so Claude Code asks you to confirm before running one of them from this view.
* `/model` and `/fast` set the main conversation's model and fast mode, so they don't run from this view.

To have the viewed agent read your message before the work it's waiting on finishes, send it with [`Ctrl+Enter` or `Ctrl+X Ctrl+S`](/docs/en/keybindings#chat-actions). Any shell command or subagent the agent is waiting on that can move to the [background](/docs/en/tools-reference#background-commands) moves there and keeps running. When the agent is writing a response, or waiting on work that can't move to the background, it keeps going and reads your message once that finishes. Requires Claude Code v2.1.286 or later.

### How forks differ from other subagents

| | Fork | Non-fork subagent |
| :- | :- | :- |
| Context | Full conversation history | Fresh context with the prompt you pass |
| System prompt and tools | Same as the parent conversation | From the subagent's [definition file](#write-subagent-files), [filtered for background runs](#available-tools) |
| Model | Same as the [parent conversation](#which-model-a-nested-subagent-runs-on) | Follows the [subagent model order](#choose-a-model) |
| Prompt cache | Shared with the parent conversation | Separate cache |

Because a fork's system prompt and tool definitions are identical to the parent, its first request reuses the parent's [prompt cache](/docs/en/prompt-caching#subagents-and-the-cache). Because of that reuse, a fork costs less than a fresh subagent for tasks that need the same context.

When Claude spawns a fork through the Agent tool, it can pass `isolation: "worktree"` so the fork's file edits are written to a separate git worktree instead of your checkout. A fork can't spawn further forks.

### Turn fork mode off

Fork mode lets Claude start a fork on its own. You can stop Claude from starting forks with a deny rule or by turning fork mode off:

* **Stop forks only**: add `"Agent(fork)"` to `permissions.deny` in your [settings](#disable-specific-subagents).
* **Turn fork mode off**: set `CLAUDE_CODE_FORK_SUBAGENT` to `0`, following the steps in [Let Claude wait for a subagent](#let-claude-wait-for-a-subagent).

While fork mode is on, Claude also can't [wait for a subagent](#run-subagents-in-foreground-or-background) other than [`web-fetch`](/docs/en/tools-reference#web-fetch-subagent) in interactive terminal, VS Code, or desktop sessions on your machine. Fork mode is on by default from Claude Code v2.1.302, and in an interactive terminal session from v2.1.232.

## Example subagents

These examples demonstrate effective patterns for building subagents. Use them as starting points, or generate a customized version with Claude.

> [!TIP]
>
> **Best practices:**
>
> * **Design focused subagents:** each subagent should excel at one specific task
> * **Write descriptions that single out one subagent:** Claude uses the description to decide when to delegate. Make each description specific enough to route to the right subagent, and keep the combined set within the [15,000-token description budget](#understand-automatic-delegation)
> * **Limit tool access:** grant only necessary permissions for security and focus
> * **Check into version control:** share project subagents with your team

### Code reviewer

A subagent that reviews code. It can change files through Bash.

```markdown theme={null}
---
name: code-reviewer
description: Expert code review specialist. Proactively reviews code for quality, security, and maintainability. Use immediately after writing or modifying code.
tools: Read, Grep, Glob, Bash
model: inherit
---

You are a senior code reviewer ensuring high standards of code quality and security.

When invoked:
1. Run git diff to see recent changes
2. Focus on modified files
3. Begin review immediately

Review checklist:
- Code is clear and readable
- Functions and variables are well-named
- No duplicated code
- Proper error handling
- No exposed secrets or API keys
- Input validation implemented
- Good test coverage
- Performance considerations addressed

Provide feedback organized by priority:
- Critical issues (must fix)
- Warnings (should fix)
- Suggestions (consider improving)

Include specific examples of how to fix issues.
```

### Debugger

A subagent that can both analyze and fix issues. Unlike the code reviewer, this one includes Edit because fixing bugs requires modifying code.

```markdown theme={null}
---
name: debugger
description: Debugging specialist for errors, test failures, and unexpected behavior. Use proactively when encountering any issues.
tools: Read, Edit, Bash, Grep, Glob
---

You are an expert debugger specializing in root cause analysis.

When invoked:
1. Capture error message and stack trace
2. Identify reproduction steps
3. Isolate the failure location
4. Implement minimal fix
5. Verify solution works

Debugging process:
- Analyze error messages and logs
- Check recent code changes
- Form and test hypotheses
- Add strategic debug logging
- Inspect variable states

For each issue, provide:
- Root cause explanation
- Evidence supporting the diagnosis
- Specific code fix
- Testing approach
- Prevention recommendations

Focus on fixing the underlying issue, not the symptoms.
```

### Data scientist

A domain-specific subagent for data analysis work. It explicitly sets `model: sonnet` for more capable analysis.

```markdown theme={null}
---
name: data-scientist
description: Data analysis expert for SQL queries, BigQuery operations, and data insights. Use proactively for data analysis tasks and queries.
tools: Bash, Read, Write
model: sonnet
---

You are a data scientist specializing in SQL and BigQuery analysis.

When invoked:
1. Understand the data analysis requirement
2. Write efficient SQL queries
3. Use BigQuery command line tools (bq) when appropriate
4. Analyze and summarize results
5. Present findings clearly

Key practices:
- Write optimized SQL queries with proper filters
- Use appropriate aggregations and joins
- Include comments explaining complex logic
- Format results for readability
- Provide data-driven recommendations

For each analysis:
- Explain the query approach
- Document any assumptions
- Highlight key findings
- Suggest next steps based on data

Always ensure queries are efficient and cost-effective.
```

### Database query validator

A subagent with Bash access whose hook blocks commands that contain common SQL write keywords. The hook lets other writes through, so connect with a read-only database user. Use a `PreToolUse` hook like this when you need finer control than the `tools` field provides.

```markdown theme={null}
---
name: db-reader
description: Execute read-only database queries. Use when analyzing data or generating reports.
tools: Bash
hooks:
  PreToolUse:
    - matcher: "Bash"
      hooks:
        - type: command
          command: "./scripts/validate-readonly-query.sh"
---

You are a database analyst with read-only access. Execute SELECT queries to answer questions about the data.

When asked to analyze data:
1. Identify which tables contain the relevant data
2. Write efficient SELECT queries with appropriate filters
3. Present results clearly with context

You cannot modify data. If asked to INSERT, UPDATE, DELETE, or modify schema, explain that you only have read access.
```

Claude Code [passes hook input as JSON](/docs/en/hooks#pretooluse-input) via stdin to hook commands. The validation script reads this JSON, extracts the command being executed, and checks it against a list of SQL write operations. If a write operation is detected, the script [exits with code 2](/docs/en/hooks#exit-code-2-behavior-per-event) to block execution and returns an error message to Claude via stderr.

Create the validation script anywhere in your project. The path must match the `command` field in your hook configuration:

```bash theme={null}
#!/bin/bash
# Blocks SQL write operations, allows SELECT queries

# Read JSON input from stdin
INPUT=$(cat)

# Extract the command field from tool_input using jq
# Exit 2 if jq can't read the input.
# A missing command becomes an empty string, so the script doesn't block the call.
COMMAND=$(echo "$INPUT" | jq -er '.tool_input.command // ""') || { echo "Blocked: can't read hook input" >&2; exit 2; }

if [ -z "$COMMAND" ]; then
  exit 0
fi

# Block write operations (case-insensitive)
if echo "$COMMAND" | grep -iE '\b(INSERT|UPDATE|DELETE|DROP|CREATE|ALTER|TRUNCATE|REPLACE|MERGE)\b' > /dev/null; then
  echo "Blocked: Write operations not allowed. Use SELECT queries only." >&2
  exit 2
fi

exit 0
```

On macOS and Linux, make the script executable:

```bash theme={null}
chmod +x ./scripts/validate-readonly-query.sh
```

On Windows, write the validation script in PowerShell and add `shell: powershell` to the hook entry. See [running hooks in PowerShell](/docs/en/hooks#windows-powershell-tool).

> [!NOTE]
>
> The system prompt tells the subagent to refuse write requests, so the hook is a backstop. If a command contains one of the keywords in the script, Claude Code blocks the command and the subagent sees the `Blocked: Write operations not allowed. Use SELECT queries only.` message.

## Next steps

Now that you understand subagents, explore these related features:

* [Distribute subagents with plugins](/docs/en/plugins/components#agents) to share subagents across teams or projects
* [Run Claude Code programmatically](/docs/en/headless) with the Agent SDK for CI/CD and automation
* [Use MCP servers](/docs/en/mcp) to give subagents access to external tools and data