# Troubleshoot installation and login
Source: https://code.claude.com/docs/en/troubleshoot-install

Fix command not found, PATH, permission, network, and authentication errors when installing or signing in to Claude Code.

If installation fails or you can't sign in, find your error below. For runtime issues after Claude Code is working, see [Troubleshooting](/docs/en/troubleshooting). For configuration problems such as settings not applying or hooks not firing, see [Debug your configuration](/docs/en/debug-your-config).

## Find your error

The following table lists install and login error messages and symptoms, with a fix for each:

| What you see | Solution |
| :- | :- |
| `command not found: claude` or `'claude' is not recognized` | [Fix your PATH](#command-not-found-claude-after-installation) |
| `Native installation exists but ... is not in your PATH` | [Add the install directory to your PATH](#verify-your-path) |
| `INFO: Could not find files for the given pattern(s).` from `where.exe claude` | [Check whether Claude Code is installed](#check-for-conflicting-installations) |
| `zsh: permission denied: /Users/you/.zshrc` or `bash: /home/you/.bashrc: Permission denied` | [Make your shell config file writable](#permission-denied-when-adding-to-your-path) |
| `syntax error near unexpected token '<'` | [Install script returns HTML](#install-script-returns-html-instead-of-a-shell-script) |
| `< was unexpected at this time` in CMD | [Install script returns HTML](#install-script-returns-html-instead-of-a-shell-script) |
| `The term 'System.Xml.XmlDocument' is not recognized` | [Install script returns HTML](#install-script-returns-html-instead-of-a-shell-script) |
| `curl: (22) The requested URL returned error: 403` | [Install script returned 403](#install-script-returns-html-instead-of-a-shell-script) |
| `curl: (56) Failure writing output to destination`, or `curl: (23)` from `curl ... \| bash` | [Check connectivity or use an alternative installer](#curl-56-failure-writing-output-to-destination) |
| `curl: (23) client returned ERROR on write` or `curl: (23) Failure writing output to destination` while saving `install.cmd` or an apt signing key | [Download to a folder you can write to](#curl-23-when-saving-a-file) |
| `Killed` during install on Linux | [Free memory or add swap space](#install-killed-on-low-memory-linux-servers) |
| `Installation was killed before it could finish` | [Fix the cause for your exit code](#installation-was-killed-before-it-could-finish) |
| `Raw mode is not supported` during install | [Rerun the installer](#raw-mode-is-not-supported-during-install) |
| `EACCES: permission denied` during install | [Fix the install directory's permissions](#permission-errors-during-installation) |
| `TLS connect error` or `SSL/TLS secure channel` | [Update CA certificates](#tls-or-ssl-connection-errors) |
| `CRYPT_E_NO_REVOCATION_CHECK` or `CRYPT_E_REVOCATION_OFFLINE` | [Work around blocked revocation checks](#tls-or-ssl-connection-errors) |
| `Failed to fetch version` or can't reach download server | [Check network and proxy settings](#check-network-connectivity), or for a certificate error, [configure corporate CA certificates](#tls-or-ssl-connection-errors) |
| `The connection dropped while downloading the update` or `Download timed out: exceeded the total deadline` | [Run the update again or set your proxy](#the-connection-dropped-while-downloading-the-update) |
| `Failed to get latest version`, `Failed to get manifest`, or `Failed to download binary` | [Find the error behind the message and fix it](#windows-install-script-download-errors) |
| `Release verification failed for Claude Code` | [Run `claude update` or `claude install` again](#release-verification-failed) |
| `Auto-update failed · Run claude doctor` in red in the session footer | [Run `claude update` from your shell](#auto-update-failed) |
| `did not return a version` from `claude update` or `claude install` | To see what the download server returns, run `curl -s https://downloads.claude.ai/claude-code-releases/latest`. In PowerShell, type `curl.exe` instead of `curl`. If the output isn't a version number, allow `downloads.claude.ai` through your network filter or proxy. Then retry the update or install |
| `irm is not recognized` or `The token '&&' is not a valid statement separator` | [Use the right command for your shell](#wrong-install-command-on-windows) |
| `Cask 'claude-code' is unavailable: No Cask with this name exists` | [Update Homebrew](#homebrew-cask-unavailable-or-outdated) |
| `Cask 'claude-code@latest' is not installed` | [Upgrade the cask you installed](#cask-is-not-installed) |
| `'bash' is not recognized as the name of a cmdlet` | [Use the Windows installer command](#wrong-install-command-on-windows) |
| `A parameter cannot be found that matches parameter name 'fsSL'` | [Use the Windows installer command](#wrong-install-command-on-windows) |
| `Claude Code on Windows requires either Git for Windows (for bash) or PowerShell` | [Install a shell](#claude-code-on-windows-requires-either-git-for-windows-for-bash-or-powershell) |
| `Claude Code does not support 32-bit Windows` | [Open Windows PowerShell, not the x86 entry](#claude-code-does-not-support-32-bit-windows) |
| `The process cannot access the file ... because it is being used by another process` | [Clear the downloads folder and retry](#the-process-cannot-access-the-file-during-windows-install) |
| `Error loading shared library` | [Wrong binary variant for your system](#linux-musl-or-glibc-binary-mismatch) |
| `Illegal instruction` | [Architecture or CPU instruction set mismatch](#illegal-instruction) |
| `cannot execute binary file: Exec format error` in WSL | [WSL1 native-binary regression](#exec-format-error-on-wsl1) |
| `Bus error` or `oh no: Bun has crashed` while a session is running | [Keep the executable readable](#bus-error-while-a-session-is-running) |
| PowerShell installer completes but `claude` is not found or shows an old version | [Add the install directory to your PATH](#verify-your-path), then open a new terminal |
| `dyld: Symbol not found`, `dyld: cannot load`, or `Abort trap` on macOS | [Binary incompatibility](#dyld-cannot-load-on-macos) |
| `claude update` hangs after `Checking for updates`, or `claude doctor` hangs with no output | [Move the directory at a shell config path](#claude-update-or-claude-doctor-hangs) |
| `Invoke-Expression` or `iex` parse errors quoting HTML tags or CSS, or `ParserError` with `ParseException` | [Install script returns HTML](#install-script-returns-html-instead-of-a-shell-script) |
| `running scripts is disabled on this system` or `PSSecurityException` | [Allow the npm shims to run](#running-scripts-is-disabled-on-this-system) |
| `Error: claude native binary not installed` | [Complete the npm install](#native-binary-not-found-after-npm-install) |
| `npm skipped the install script` | [Fix an npm 12 install](#fix-an-npm-12-install) |
| `Native package "<name>" not found in full` during an npm install or update | Free up space if the disk is full, then run the install again |
| `npm error code ENOTEMPTY` during update or reinstall | [Remove the leftover package directory](#npm-enotempty-during-update-or-reinstall) |
| `'claude' is not recognized` right after an update on Windows | [Restore `claude.exe` from its backup](#claude-exe-missing-after-an-update-on-windows) |
| `Couldn't start C:\Users\you\.local\bin\claude.exe` | Right after an update, [restore `claude.exe` from its backup](#claude-exe-missing-after-an-update-on-windows). Otherwise, follow the fix in the message |
| On Windows, the install command prints script text and nothing installs | [Run the complete install command](#wrong-install-command-on-windows) |
| `App unavailable in region` | Claude Code is not available in your country. See [supported countries](https://www.anthropic.com/supported-countries). |
| `unable to get local issuer certificate` | [Configure corporate CA certificates](#tls-or-ssl-connection-errors) |
| `OAuth error`, `That doesn't look like the full code`, or `403 Forbidden` | [Fix authentication](#login-and-authentication) |
| `Claude Code access has not been granted for this account` | [Get a role that includes Claude Code](#claude-code-access-has-not-been-granted-for-this-account) |
| `That code wasn't accepted` | Sign in again and paste the new code |
| `Unable to connect to Anthropic services` during setup | See [Unable to connect to Anthropic services](/docs/en/errors#unable-to-connect-to-anthropic-services) in the Error reference |
| `Could not load the default credentials` or `Could not load credentials from any providers` | [Amazon Bedrock, Google Cloud's Agent Platform, or Microsoft Foundry credentials](#bedrock-agent-platform-or-foundry-credentials-not-loading) |
| `ChainedTokenCredential authentication failed` or `CredentialUnavailableError` | [Amazon Bedrock, Google Cloud's Agent Platform, or Microsoft Foundry credentials](#bedrock-agent-platform-or-foundry-credentials-not-loading) |
| `API Error: 500`, `529 Overloaded`, `429`, or other 4xx and 5xx errors not listed above | See the [Error reference](/docs/en/errors) |

If your issue isn't listed, work through the diagnostic checks below to narrow down the cause.

> [!TIP]
>
> If you'd rather skip the terminal entirely, the [Claude Code Desktop app](/docs/en/desktop-quickstart) lets you install and use Claude Code through a graphical interface. Download it for [macOS](https://claude.ai/claude-code/desktop-download?platform=mac\&utm_source=claude_code\&utm_medium=docs) or [Windows](https://claude.ai/claude-code/desktop-download?platform=win\&utm_source=claude_code\&utm_medium=docs) and start coding without any command-line setup. On Linux, install the app with apt by following the [Linux install instructions](/docs/en/desktop-linux).

## Run diagnostic checks

### Check network connectivity

The installer downloads from `downloads.claude.ai`. Verify you can reach it:

> [tab] macOS/Linux
>
> ```bash theme={null}
> curl -sI https://downloads.claude.ai/claude-code-releases/latest
> ```

> [tab] Windows PowerShell
>
> ```powershell theme={null}
> curl.exe -sI https://downloads.claude.ai/claude-code-releases/latest
> ```
>
> PowerShell aliases `curl` to `Invoke-WebRequest`, which rejects the `-sI` flags, so call `curl.exe` explicitly.

You reached the server if the first line shows a `200` status. You see `HTTP/2 200` on macOS and Linux, and `HTTP/1.1 200 OK` from the `curl.exe` included with Windows. Other results point to the cause:

* `403`: usually a proxy or network filter blocking the host, or Claude Code is [not available in your region](https://www.anthropic.com/supported-countries)
* `5xx`: usually a temporary service issue; wait a few minutes and retry

If you see no output, or the installer shows `Could not resolve host` or a connection timeout, the connection failed, so check for these causes:

* Corporate firewalls or proxies blocking `downloads.claude.ai`
* Regional network restrictions: try a VPN or alternative network
* TLS/SSL issues: see [TLS or SSL connection errors](#tls-or-ssl-connection-errors)

If you're behind a corporate proxy, set `HTTPS_PROXY` and `HTTP_PROXY` to your proxy's address before installing. Ask your IT team for the proxy URL if you don't know it, or check your browser's proxy settings.

This example sets both proxy variables, then runs the installer through your proxy:

> [tab] macOS/Linux
>
> ```bash theme={null}
> export HTTP_PROXY=http://proxy.example.com:8080
> export HTTPS_PROXY=http://proxy.example.com:8080
> curl -fsSL https://claude.ai/install.sh | bash
> ```

> [tab] Windows PowerShell
>
> In Windows PowerShell 5.1, the version included with Windows, make sure your proxy is also set on the Windows **Settings > Network & internet > Proxy** page. The install script downloads through that proxy.
>
> Then run these commands in a new PowerShell window:
>
> ```powershell theme={null}
> $env:HTTP_PROXY = 'http://proxy.example.com:8080'
> $env:HTTPS_PROXY = 'http://proxy.example.com:8080'
> irm https://claude.ai/install.ps1 | iex
> ```

### Verify your PATH

If installation succeeded but you get a `command not found` or `not recognized` error when running `claude`, the install directory isn't in your PATH. Your shell searches for programs in directories listed in PATH, and the installer places `claude` at `~/.local/bin/claude` on macOS/Linux or `%USERPROFILE%\.local\bin\claude.exe` on Windows.

If you still have the installer's output, these lines give your next step:

* **`Added to PATH`**: the installer updated your PATH, so take the step on the `Next:` line, such as opening a new terminal.
* **`Setup notes:`**: follow the fix printed with `Native installation exists but ~/.local/bin is not in your PATH.` on macOS and Linux, or `Native installation exists but C:\Users\you\.local\bin is not in your PATH.` on Windows. To see why the installer didn't update your PATH, check [Setups where you add Claude Code to PATH yourself](#setups-where-you-add-claude-code-to-path-yourself).

> [!NOTE]
>
> The [VS Code extension](/docs/en/vs-code) does not place `claude` at this location. It bundles a private copy of the CLI inside the extension directory for its own chat panel and does not add it to PATH. If you have only installed the extension, `~/.local/bin/claude` will not exist. Run the [standalone install](/docs/en/setup) to use `claude` from a terminal, then continue below.

If you installed before v2.1.361, the installer left your PATH unchanged, and updates don't change it. Unless yours is one of the [setups where you add it yourself](#setups-where-you-add-claude-code-to-path-yourself), run the install command again to have the installer add Claude Code to your PATH. To stay on your channel or version, use the [command that installs it](/docs/en/setup#install-a-specific-version).

First check that the program is there at all, then check whether its folder is in your PATH. The PATH fix is permanent, so you apply it once. Pick your platform's tab and run its commands there: in your terminal on macOS and Linux, or in PowerShell or Command Prompt on Windows.

> [tab] macOS/Linux
>
> Check that the installer put the program in place:
>
> ```bash theme={null}
> ls -la ~/.local/bin/claude
> ```
>
> * **`No such file or directory`**: there's no native install. If you haven't installed Claude Code another way, such as with npm, Homebrew, or a Linux package manager, [install Claude Code](/docs/en/setup#install-claude-code). If you installed it another way, see [Check for conflicting installations](#check-for-conflicting-installations).
> * **A listing for the file**: the program is there. Check your PATH next.
>
> List your PATH entries and filter for the install folder:
>
> ```bash theme={null}
> echo $PATH | tr ':' '\n' | grep -Fx "$HOME/.local/bin"
> ```
>
> * **`/Users/you/.local/bin` or `/home/you/.local/bin`**: the install folder is in your PATH. Skip to [Check for conflicting installations](#check-for-conflicting-installations).
> * **No output**: add `~/.local/bin` to your PATH with the two commands for your shell.
>
> The first command saves a PATH line to your shell configuration file and prints nothing when it works. The second applies that line to the window you're in.
>
> For Zsh, the default on macOS:
>
> ```bash theme={null}
> printf '\nexport PATH="$HOME/.local/bin:$PATH"\n' >> ~/.zshrc
> source ~/.zshrc
> ```
>
> For Bash on Linux, where it's the default on most distributions:
>
> ```bash theme={null}
> printf '\nexport PATH="$HOME/.local/bin:$PATH"\n' >> ~/.bashrc
> source ~/.bashrc
> ```
>
> For Bash on macOS, add the line to `~/.bash_profile` instead. Terminal on macOS starts Bash as a login shell, which ignores `~/.bashrc` and reads only the first of `~/.bash_profile`, `~/.bash_login`, or `~/.profile` that exists. If you already have a `~/.bash_login` or `~/.profile` and no `~/.bash_profile`, put the line in that file rather than creating `~/.bash_profile`:
>
> ```bash theme={null}
> printf '\nexport PATH="$HOME/.local/bin:$PATH"\n' >> ~/.bash_profile
> source ~/.bash_profile
> ```
>
> Alternatively, close and reopen your terminal.
>
> If the `printf` command prints `permission denied`, see [`permission denied` when adding to your PATH](#permission-denied-when-adding-to-your-path).
>
> For other shells such as fish or Nushell, add `~/.local/bin` to your PATH using your shell's own configuration syntax, then restart your terminal.
>
> Verify the fix worked:
>
> ```bash theme={null}
> claude --version
> ```
>
> If `claude` is still not found, check these causes:
>
> * **The terminal predates the change**: a window that was already open keeps its old PATH, and a terminal inside an editor takes its PATH from the editor. Open a new window, or quit and reopen the editor.
> * **The line wasn't saved**: run `grep -n '.local/bin' ~/.zshrc`, using your shell's file name. It prints the line with its line number when the line is there. If it prints nothing, run the two PATH commands again.
> * **The line went to another shell's file**: run `echo $0` to see your shell, then run the two PATH commands for that shell.

> [tab] Windows PowerShell
>
> Check that the installer put the program in place:
>
> ```powershell theme={null}
> Test-Path "$env:USERPROFILE\.local\bin\claude.exe"
> ```
>
> * **`False`**: there's no native install. If you haven't installed Claude Code another way, such as with npm or WinGet, [install Claude Code](/docs/en/setup#install-claude-code). If you installed it another way, see [Check for conflicting installations](#check-for-conflicting-installations).
> * **`True`**: the program is there. Check your PATH next.
>
> List your PATH entries and filter for the install folder:
>
> ```powershell theme={null}
> $env:PATH -split ';' | Select-String '\.local\\bin'
> ```
>
> If this prints `C:\Users\you\.local\bin`, the directory is in your PATH and you can skip to [Check for conflicting installations](#check-for-conflicting-installations). If there's no output, add the install directory to your User PATH:
>
> ```powershell theme={null}
> $currentPath = [Environment]::GetEnvironmentVariable('PATH', 'User')
> [Environment]::SetEnvironmentVariable('PATH', ("$currentPath;$env:USERPROFILE\.local\bin" -replace ';+', ';').TrimStart(';'), 'User')
> ```
>
> Restart your terminal for the change to take effect.
>
> Verify the fix worked:
>
> ```powershell theme={null}
> claude --version
> ```
>
> If `claude` is still not found in a new terminal, check these causes:
>
> * **The terminal runs inside an editor**: it takes its PATH from the editor, so quit and reopen the editor.
> * **The change wasn't saved**: run `[Environment]::GetEnvironmentVariable('PATH', 'User')` and look for `.local\bin` in the PATH it prints. If it's missing, run the two commands again.

> [tab] Windows CMD
>
> Check that the installer put the program in place:
>
> ```batch theme={null}
> dir "%USERPROFILE%\.local\bin\claude.exe"
> ```
>
> * **`File Not Found` or `The system cannot find the path specified.`**: there's no native install. If you haven't installed Claude Code another way, such as with npm or WinGet, [install Claude Code](/docs/en/setup#install-claude-code). If you installed it another way, see [Check for conflicting installations](#check-for-conflicting-installations).
> * **A listing for `claude.exe`**: the program is there. Check your PATH next.
>
> List your PATH entries and filter for the install folder:
>
> ```batch theme={null}
> echo %PATH% | findstr /i "local\bin"
> ```
>
> If there's no output, open System Settings, go to Environment Variables, and add `%USERPROFILE%\.local\bin` to your User PATH variable. Restart your terminal.
>
> Verify the fix worked:
>
> ```batch theme={null}
> claude --version
> ```
>
> If `claude` is still not found in a new terminal, a terminal inside an editor takes its PATH from the editor, so quit and reopen the editor too.

#### Setups where you add Claude Code to PATH yourself

If your shell can't find `claude` in a new terminal, [add the install directory to your PATH](#verify-your-path).

This table lists some of the setups where the Claude Code installer leaves your PATH unchanged, and how to tell whether yours is one:

| Setup | How to tell |
| :- | :- |
| Managed settings | Your organization's [managed settings](/docs/en/managed-settings) apply on this computer |
| Company Mac | `/Library/Managed Preferences` has a `.plist` file for an app that isn't Apple's |
| Windows work account | The `USERDOMAIN` and `COMPUTERNAME` environment variables have different values |
| WSL | You ran the installer inside WSL |
| CI | The `CI` environment variable is `true` or `1` |
| No terminal | The installer's output was redirected, as with `> install.log` or in a container build |
| Another install | A different `claude` is still in your PATH after the installer runs. See [Check for conflicting installations](#check-for-conflicting-installations) |
| Opted out | You set [`CLAUDE_CODE_INSTALL_SKIP_PATH`](/docs/en/env-vars) to `1` |
| Another shell | On macOS or Linux, your shell isn't Zsh, Bash, or fish |
| Symlinked startup file | On macOS or Linux, your shell's startup file, such as `~/.zshrc`, is a symlink |

### Check for conflicting installations

Multiple Claude Code installations can cause version mismatches or unexpected behavior. Check what's installed:

> [tab] macOS/Linux
>
> List all `claude` binaries found in your PATH:
>
> ```bash theme={null}
> which -a claude
> ```
>
> If this prints `claude not found`, a `no claude in` line, or nothing, no `claude` is on your PATH.
>
> A path ending in `.local/share/claude/bin/claude` is part of the native install.
>
> Check for a legacy local npm install in `~/.claude/local/`:
>
> ```bash theme={null}
> ls -la ~/.claude/local/
> ```
>
> If this prints `No such file or directory`, nothing is installed at that location.
>
> Check for an npm global install:
>
> ```bash theme={null}
> npm -g ls @anthropic-ai/claude-code 2>/dev/null
> ```
>
> Check whether the native installer placed a binary:
>
> ```bash theme={null}
> ls -la ~/.local/bin/claude
> ```
>
> The output shows what is at that path:
>
> * **A symlink into `~/.local/share/claude/versions/`**: the native install is there.
> * **Your own launcher**: see [Custom launchers](/docs/en/setup#custom-launchers).
> * **`No such file or directory`**: there's no native install. If you haven't installed Claude Code another way, such as with npm, Homebrew, or a Linux package manager, [install Claude Code](/docs/en/setup#install-claude-code).
>
> If `~/.local/bin/claude` exists but `which -a claude` didn't list either that file or `~/.local/share/claude/bin/claude`, see [Verify your PATH](#verify-your-path).

> [tab] Windows PowerShell
>
> List all `claude` binaries found in your PATH:
>
> ```powershell theme={null}
> where.exe claude
> ```
>
> If this prints `INFO: Could not find files for the given pattern(s).`, no `claude` is on your PATH.
>
> A path ending in `.local\share\claude\bin\claude.exe` is part of the native install.
>
> Check whether the native installer placed a binary:
>
> ```powershell theme={null}
> Test-Path "$env:USERPROFILE\.local\bin\claude.exe"
> ```
>
> * **`True`**: the native install is there. If `where.exe` found nothing, its folder isn't in your PATH: see [Verify your PATH](#verify-your-path).
> * **`False`**: there's no native install. If you haven't installed Claude Code another way, such as with npm or WinGet, [install Claude Code](/docs/en/setup#install-claude-code).

If you find multiple installations, keep only one. The native install at `~/.local/bin/claude` on macOS/Linux or `%USERPROFILE%\.local\bin\claude.exe` on Windows is recommended. Remove the extras:

Uninstall an npm global install:

```bash theme={null}
npm uninstall -g @anthropic-ai/claude-code
```

Remove the legacy local npm install:

> [tab] macOS/Linux
>
> ```bash theme={null}
> rm -rf ~/.claude/local
> ```

> [tab] Windows PowerShell
>
> ```powershell theme={null}
> Remove-Item -Recurse -Force "$env:USERPROFILE\.claude\local"
> ```

Remove a Homebrew install on macOS. If you installed the `claude-code@latest` cask, substitute that name:

```bash theme={null}
brew uninstall --cask claude-code
```

Remove a WinGet install on Windows:

```powershell theme={null}
winget uninstall Anthropic.ClaudeCode
```

#### Run the native version when you can't uninstall the npm one

If `npm uninstall -g` fails with a permission error on macOS or Linux, put `~/.local/bin` first in your PATH so your shell finds the native `claude` before the npm one.

1. If `~/.local/bin/claude` doesn't exist, run `claude install` to create it
2. Move `~/.local/bin` to the front of your PATH with the Zsh or Bash `export PATH` commands in [Verify your PATH](#verify-your-path), even if `~/.local/bin` is already in your PATH
3. In a new terminal, check that `which -a claude` lists `/Users/you/.local/bin/claude` or `/home/you/.local/bin/claude` first

### Check directory permissions

An install that fails on permissions names the path it couldn't create or write. On Windows the install writes under `%USERPROFILE%`, which is writable by your user by default, so this section rarely applies there.

On macOS and Linux the install writes to these locations:

* `~/.claude/downloads/`: where the install command puts the downloaded binary
* `~/.local/bin/`: the `claude` launcher
* `~/.local/share/claude/`: each version it downloads
* `~/.local/state/claude/`: its lock files
* `~/.cache/claude/`: staged downloads
* [`~/.claude.json`](/docs/en/claude-directory): your global config file, where the installer records the install method
* Shell startup files, such as `~/.zshrc`: a `PATH` line, when the installer prints `Added to PATH`

If you set one of these environment variables in your shell, the install writes to a different location:

| Variable | Install writes to | Instead of |
| :- | :- | :- |
| `XDG_DATA_HOME` | `$XDG_DATA_HOME/claude/versions/` | `~/.local/share/claude/versions/` |
| `XDG_STATE_HOME` | `$XDG_STATE_HOME/claude/` | `~/.local/state/claude/` |
| `XDG_CACHE_HOME` | `$XDG_CACHE_HOME/claude/` | `~/.cache/claude/` |
| [`CLAUDE_CONFIG_DIR`](/docs/en/env-vars) | `$CLAUDE_CONFIG_DIR/.claude.json` | `~/.claude.json` |

In Bash or Zsh, create missing directories and check whether each one is writable:

```bash theme={null}
for dir in ~/.claude/downloads ~/.local/bin ~/.local/share/claude ~/.local/state/claude ~/.cache/claude; do
  mkdir -p "$dir" && test -w "$dir" && echo "writable: $dir" || echo "not writable: $dir"
done
```

If a directory isn't writable, or the install error names a path inside one, take ownership of all these directories.

The first `chown` is for `~/.local/bin` and the parent directories, and the second is for the install directories and their contents:

```bash theme={null}
sudo mkdir -p ~/.claude/downloads ~/.local/bin ~/.local/share/claude ~/.local/state/claude ~/.cache/claude
sudo chown -h $(whoami) ~/.claude ~/.local ~/.local/bin ~/.local/share ~/.local/state ~/.cache
sudo chown -R $(whoami) ~/.claude/downloads ~/.local/share/claude ~/.local/state/claude ~/.cache/claude
```

Then run the [install command](/docs/en/setup#install-claude-code) again.

### Verify the binary works

If `claude --version` prints a version but `claude` crashes or hangs on startup, run these checks to narrow down the cause. If `claude --version` says command not found, go to [Verify your PATH](#verify-your-path) first; the commands below assume `claude` is on your PATH.

Confirm the binary exists and is executable:

> [tab] macOS/Linux
>
> ```bash theme={null}
> ls -la "$(command -v claude)"
> ```

> [tab] Windows PowerShell
>
> ```powershell theme={null}
> Get-Command claude | Select-Object Source
> ```

On Linux, check for missing shared libraries. If `ldd` shows missing libraries, you may need to install system packages. On Alpine Linux and other musl-based distributions, see [Linux musl or glibc binary mismatch](#linux-musl-or-glibc-binary-mismatch).

```bash theme={null}
ldd "$(command -v claude)" | grep "not found"
```

Confirm the binary can execute:

```bash theme={null}
claude --version
```

## Common installation issues

These are the most frequently encountered installation problems and their solutions.

### Install script returns HTML instead of a shell script

The install command fails with one of these errors when what it downloaded isn't the install script.

**Bash or Zsh**: the error quotes the first line of the returned page.

```text theme={null}
bash: line 1: syntax error near unexpected token `<'
bash: line 1: `<!DOCTYPE html>'
```

**PowerShell, parse errors**: the errors point into the returned page, with `iex` trying to run HTML and CSS as PowerShell.

```text theme={null}
iex : At line:1 char:2310
+ ... igin="anonymous"/><script type="text/javascript">!function(o,c){var n ...
Missing argument in parameter list.
...
```

The wording varies with the PowerShell version and system language: you may see `Missing expression after unary operator '--'` or a `ParserError` with `ParseException` instead. HTML tags or CSS in the quoted text identify this failure. If you download with `-OutFile install.ps1` instead, the saved file is the same web page, so that doesn't help either.

**PowerShell, `System.Xml.XmlDocument`**: the error names this type instead of quoting the page.

```text theme={null}
System.Xml.XmlDocument : The term 'System.Xml.XmlDocument' is not recognized as the name of a cmdlet, function, script
file, or operable program.
```

When `irm` can parse the response as XML, it returns an XML object instead of text, and `iex` then tries to run that object's type name as a command. The install script is PowerShell code and doesn't parse as XML, so this error also means the response was something other than the script. The wording around the type name varies with the PowerShell version and system language, but `System.Xml.XmlDocument` itself stays the same, so match on the type name.

**CMD**: you see this error, followed by the HTML of the returned page.

```text theme={null}
< was unexpected at this time.

C:\Users\you><!DOCTYPE html>...
```

The first line appears in your system language, so look for the HTML that follows it.

**A 403 with no page**: depending on how the request was routed, curl reports a 403 status with no HTML body.

```text theme={null}
curl: (22) The requested URL returned error: 403
```

These all mean the install URL returned a web page, an XML document, or an error status instead of the install script. If the error output quotes "App unavailable in region," Claude Code isn't available in your country. See [supported countries](https://www.anthropic.com/supported-countries).

A bare 403 with no body often has the same cause, but it can also come from a corporate proxy or firewall blocking the download. If you are in a supported country and still see the 403, work through [Check network connectivity](#check-network-connectivity) before trying the alternative installers below, since those reach the same hosts.

Otherwise, this can happen due to network issues, regional routing, or a temporary service disruption.

**Solutions:**

1. **Retry after a few minutes**: the issue is often temporary. Wait and try the original command again.

2. **Use an alternative install method**: unlike a native install, a Homebrew or WinGet install [doesn't update itself by default](/docs/en/setup#auto-updates).

   On macOS, install via Homebrew:

   ```bash theme={null}
   brew install --cask claude-code
   ```

   On Windows, install via WinGet:

   ```powershell theme={null}
   winget install Anthropic.ClaudeCode
   ```

   Then run `claude --version` to confirm: the command prints a version number such as `2.1.211 (Claude Code)`. If the shell reports `claude` isn't found, open a new terminal window and retry: the session you installed from keeps its old `PATH`.

### `command not found: claude` after installation

The install finished but `claude` doesn't work. The exact error varies by platform:

| Platform | Error message |
| :- | :- |
| macOS | `zsh: command not found: claude` |
| Linux | `bash: claude: command not found` |
| Windows CMD | `'claude' is not recognized as an internal or external command` |
| PowerShell | `claude : The term 'claude' is not recognized as the name of a cmdlet` |

On Windows, if the error started right after Claude Code updated, see [restore `claude.exe` from its backup](#claude-exe-missing-after-an-update-on-windows).

Otherwise, see [Verify your PATH](#verify-your-path) for the fix on each platform.

### `permission denied` when adding to your PATH

When you add `~/.local/bin` to your PATH, either of these errors means you can't write to your shell configuration file:

* `zsh: permission denied: /Users/you/.zshrc`
* `bash: /home/you/.bashrc: Permission denied`

To see who owns the file, run this command in your terminal, with the file named in your error in place of `~/.zshrc`:

```bash theme={null}
ls -l ~/.zshrc
```

The third field of the output is the owner.

* **The owner is another user, such as `root`**: take ownership with `sudo chown $(whoami) ~/.zshrc`, which requires administrator rights.
* **The owner is you**: the file is read-only. Make it writable with `chmod u+w ~/.zshrc`.

Then run the two PATH commands for your shell in [Verify your PATH](#verify-your-path) again.

### `curl: (56) Failure writing output to destination`

The `curl ... | bash` command downloads the script and pipes it to Bash for execution. This error, and the related `curl: (23) Failure writing output to destination`, means Bash did not receive the complete script. Exit code 56 indicates the download itself was interrupted, and exit code 23 indicates curl could not write what it received to the pipe, usually because Bash exited early.

Test that you can reach `downloads.claude.ai` with the check in [Check network connectivity](#check-network-connectivity). If you reached the server, the original failure was likely intermittent; retry the install command. You can also [try an alternative install method](/docs/en/setup#install-claude-code).

### `curl: (23)` when a command saves a file

If you see `curl: (23) client returned ERROR on write` or `curl: (23) Failure writing output to destination` from a command that saves a download, curl couldn't write the file. Give curl a folder it can write to:

* **Windows CMD install command, with no [`Failed to ...` line](#windows-install-script-download-errors) after the curl error**: the command saves `install.cmd` in the current folder, and you may not have permission to write to a folder such as `C:\Windows\System32` or `C:\`. To move to your home folder, run `cd /d "%USERPROFILE%"`, then run the install command again.
* **apt signing key download on Linux**: copy the download command again, with its `sudo`, from the steps for [Claude Code packages](/docs/en/setup#install-with-linux-package-managers) or the [desktop app](/docs/en/desktop-linux#install). If the folder in that command's key path is missing, create it with `sudo install -d -m 0755` and the folder's path.

### Homebrew cask unavailable or outdated

Homebrew reports `Error: Cask 'claude-code' is unavailable: No Cask with this name exists` when your local copy of the Homebrew cask index predates the cask's publication. Refresh the index and retry:

```bash theme={null}
brew update
brew install --cask claude-code
```

If Homebrew installs an older Claude Code version than you expect, the same stale index is usually the cause. The `claude-code` cask tracks the stable channel and is typically about one week behind the latest release; for the newest version run `brew install --cask claude-code@latest` instead. See [Configure release channel](/docs/en/setup#configure-release-channel) for the difference between the two casks.

### `Cask 'claude-code@latest' is not installed`

Homebrew offers two casks, `claude-code` and `claude-code@latest`. Running `brew upgrade --cask claude-code@latest` when that cask isn't the one installed prints `Error: Cask 'claude-code@latest' is not installed.` To see which cask you have, run this in your terminal:

```bash theme={null}
brew list --cask | grep claude-code
```

Upgrade the cask it prints. If it prints nothing, neither cask is installed.

### TLS or SSL connection errors

Errors such as these mean the TLS handshake failed:

* `curl: (35) TLS connect error`
* `schannel: next InitializeSecurityContext failed`
* PowerShell's `Could not create SSL/TLS secure channel`
* PowerShell's `Could not establish trust relationship for the SSL/TLS secure channel`

For `CRYPT_E_NO_REVOCATION_CHECK` or `CRYPT_E_REVOCATION_OFFLINE`, go to step 4.

**Solutions:**

1. **Update your system CA certificates**:

   On Ubuntu/Debian:

   ```bash theme={null}
   sudo apt-get update && sudo apt-get install ca-certificates
   ```

   On macOS, the system curl uses the Keychain trust store; updating macOS itself updates the root certificates.

2. **In Windows PowerShell 5.1, enable TLS 1.2**:
   ```powershell theme={null}
   [Net.ServicePointManager]::SecurityProtocol = [Net.SecurityProtocolType]::Tls12
   ```
   Then run the installer in the same window:
   ```powershell theme={null}
   irm https://claude.ai/install.ps1 | iex
   ```

3. **Check for proxy or firewall interference**: corporate proxies that perform TLS inspection can cause these errors, including `unable to get local issuer certificate`, `unable to verify the first certificate`, and `SELF_SIGNED_CERT_IN_CHAIN`. Make the install download trust your corporate proxy's CA:

   > [tab] macOS/Linux
   >
   > Set `CURL_CA_BUNDLE` for the install script's `curl` downloads, and [`NODE_EXTRA_CA_CERTS`](/docs/en/network-config#custom-ca-certificates) for the `claude install` command the script then runs. Ask your IT team for a PEM file with your proxy's root CA certificate if you don't have it. This example sets both to your proxy's CA file and runs the script in the same terminal:
   >
   > ```bash theme={null}
   > export CURL_CA_BUNDLE=/path/to/corporate-ca.pem
   > export NODE_EXTRA_CA_CERTS=/path/to/corporate-ca.pem
   > curl -fsSL https://claude.ai/install.sh | bash
   > ```
   >
   > If the install still fails with one of those certificate errors, ask your IT team for a file with both the public root certificates and your proxy's full CA chain. Then set both variables to that file.

   > [tab] Windows PowerShell
   >
   > The PowerShell installer downloads through .NET, which validates TLS against the Windows certificate store. Ask your IT team to add the proxy's CA certificate to the Windows store if it isn't already there, then run the installer:
   >
   > ```powershell theme={null}
   > irm https://claude.ai/install.ps1 | iex
   > ```

   For Claude Code itself once installed, set `NODE_EXTRA_CA_CERTS` so API requests trust the same bundle:

   > [tab] macOS/Linux
   >
   > ```bash theme={null}
   > export NODE_EXTRA_CA_CERTS=/path/to/corporate-ca.pem
   > ```

   > [tab] Windows PowerShell
   >
   > ```powershell theme={null}
   > $env:NODE_EXTRA_CA_CERTS = 'C:\path\to\corporate-ca.pem'
   > ```

4. **On Windows, work around blocked revocation checks**. The errors `CRYPT_E_NO_REVOCATION_CHECK (0x80092012)` and `CRYPT_E_REVOCATION_OFFLINE (0x80092013)` mean curl reached the server but your network blocks the certificate revocation lookup, which is common behind corporate firewalls. If the failing command is the `curl` that downloads `install.cmd`, rerun it from a Command Prompt with `--ssl-revoke-best-effort` added:
   ```batch theme={null}
   curl --ssl-revoke-best-effort -fsSL https://claude.ai/install.cmd -o install.cmd && install.cmd && del install.cmd
   ```
   When the script's own downloads hit the same errors, it retries them with best-effort revocation checking automatically, so the flag is only needed on the command you run yourself. Best-effort checking tolerates an unreachable revocation server but still rejects a certificate that is known to be revoked, matching how browsers handle revocation. You can also avoid curl's revocation check entirely by running the PowerShell installer from PowerShell, which downloads through .NET and doesn't fail when the revocation server is unreachable:
   ```powershell theme={null}
   irm https://claude.ai/install.ps1 | iex
   ```
   You can also install with `winget install Anthropic.ClaudeCode`, which avoids curl entirely.

### `Failed to fetch version from downloads.claude.ai`

The end of the message gives the reason. If it's a certificate error such as `unable to verify the first certificate`, see [TLS or SSL connection errors](#tls-or-ssl-connection-errors). For any other reason, see [Check network connectivity](#check-network-connectivity).

### `Failed to get latest version`, `Failed to get manifest`, or `Failed to download binary`

These messages mean the Windows install script stopped while getting the version number, the manifest, or the binary from `downloads.claude.ai`. Find the specific error after the message's first colon in PowerShell, or in the `curl` line printed above the message in CMD.

Fix the cause if it's a locked file, a TLS error, or your network, then run the install command again:

* **`The process cannot access the file`**: [clear the Claude Code downloads folder](#the-process-cannot-access-the-file-during-windows-install)
* **A TLS or certificate error, such as `SSL/TLS secure channel` or `schannel`**: follow [TLS or SSL connection errors](#tls-or-ssl-connection-errors)
* **Any other error with `Failed to get latest version`**: run the check in [Check network connectivity](#check-network-connectivity) and fix any problem it shows
* **Any other error with `Failed to get manifest` or `Failed to download binary`**: run the install command again

If the same specific error comes back, [report the problem](#still-stuck).

### The connection dropped while downloading the update

The connection to the download server closed while `claude install` or `claude update` was fetching the Claude Code binary, and the retries didn't recover.

```text theme={null}
The connection dropped while downloading the update (attempt 3/3: aborted). Check your network — proxies sometimes cut off large downloads.
```

The text in parentheses names which attempt failed and the underlying network error. `claude update` precedes the message with `Failed to install native update`.

A download that stays connected but doesn't finish within 10 minutes fails with `Download timed out: exceeded the total deadline` instead. The steps below apply to both messages.

**What to do:**

* Run `claude update` again. For the timed-out message, run it again from a faster or less throttled network.
* If your network requires a proxy, set `HTTPS_PROXY` before running the installer or `claude update`. See [Check network connectivity](#check-network-connectivity).
* If a corporate proxy keeps closing the transfer, ask your network team to allow the full download from `downloads.claude.ai`. See [Network access requirements](/docs/en/network-config#network-access-requirements).

Before v2.1.202, a single dropped connection failed the download immediately with the bare error `aborted` instead of retrying.

### Release verification failed for Claude Code

This message from `claude update` or `claude install` means Claude Code couldn't confirm that the release it was about to install is genuine, so it installed nothing. Any version you already have keeps working.

```text theme={null}
Release verification failed for Claude Code <version> (<reason>). The update was not installed.
```

Take the step that matches the value in parentheses in your message:

* **A value that starts with `sidecar_fetch_`**: run the same command again from your shell. `claude update` succeeded if it prints a line that ends with `to version <new version>`, and `claude install` succeeded if it prints `Claude Code successfully installed!`.
* **Any other value**: try the same command again later

With any value, if the message repeats, [report the problem](#still-stuck) and include the full message.

### `Auto-update failed · Run claude doctor` in the session footer

This red line means Claude Code tried to update itself in the background and the update didn't install. You can keep working without doing anything.

The line points you to `claude doctor`, whose `Last update attempt: failed (install_failed)` line gives a date but no cause. To finish the update or see why it failed, run `claude update` in your shell instead. If that install fails too, look for the error `claude update` prints under [Find your error](#find-your-error).

### Wrong install command on Windows

If you see `'irm' is not recognized`, `The token '&&' is not a valid statement separator`, `A parameter cannot be found that matches parameter name 'fsSL'`, or `'bash' is not recognized as the name of a cmdlet`, you copied the install command for a different shell or operating system. If the command prints the script's text instead of installing anything, you ran only part of it.

* **`irm` not recognized**: you're in CMD, not PowerShell. You have two options:

  Open PowerShell by searching for "PowerShell" in the Start menu, then run the original install command:

  ```powershell theme={null}
  irm https://claude.ai/install.ps1 | iex
  ```

  Or stay in CMD and use the CMD installer instead:

  ```batch theme={null}
  curl -fsSL https://claude.ai/install.cmd -o install.cmd && install.cmd && del install.cmd
  ```

* **`&&` not a valid statement separator**: you're in PowerShell but ran the CMD installer command. Use the PowerShell installer:
  ```powershell theme={null}
  irm https://claude.ai/install.ps1 | iex
  ```

* **`A parameter cannot be found that matches parameter name 'fsSL'`**: you ran the macOS/Linux `curl -fsSL ... | bash` installer in Windows PowerShell, where `curl` is an alias for `Invoke-WebRequest` and rejects the `-fsSL` flags. Use the PowerShell installer instead:
  ```powershell theme={null}
  irm https://claude.ai/install.ps1 | iex
  ```

* **`bash` not recognized**: you ran the macOS/Linux installer on Windows. Use the PowerShell installer instead:
  ```powershell theme={null}
  irm https://claude.ai/install.ps1 | iex
  ```

* **The command prints script text instead of installing**: you ran the download half of the command without the part that executes it. `irm https://claude.ai/install.ps1` on its own prints the downloaded script to the terminal. Pipe it to `iex` to run it:

  ```powershell theme={null}
  irm https://claude.ai/install.ps1 | iex
  ```

  In CMD, `curl -fsSL https://claude.ai/install.cmd` without `-o` prints the batch script instead of saving it. Run the complete command:

  ```batch theme={null}
  curl -fsSL https://claude.ai/install.cmd -o install.cmd && install.cmd && del install.cmd
  ```

Whichever installer you use, confirm it worked: open a new terminal and run `claude --version`, which prints a version number such as `2.1.211 (Claude Code)`.

### `running scripts is disabled on this system`

Installing or running Claude Code through npm on Windows can fail with a `SecurityError`:

```text theme={null}
npm : File C:\Program Files\nodejs\npm.ps1 cannot be loaded because running scripts is disabled on this system. For more information, see about_Execution_Policies at https:/go.microsoft.com/fwlink/?LinkID=135170.
...
    + CategoryInfo          : SecurityError: (:) [], PSSecurityException
```

The same error names `claude.ps1` when you run `claude` after an npm install. PowerShell's execution policy is blocking the `.ps1` launcher scripts that npm creates for its commands.

**Solutions:**

1. **Allow locally created scripts for your user**, then retry:
   ```powershell theme={null}
   Set-ExecutionPolicy -ExecutionPolicy RemoteSigned -Scope CurrentUser
   ```
2. **Call the `.cmd` launcher instead**: `npm.cmd` and `claude.cmd` do the same job, and the policy doesn't cover them.
3. **Use the [PowerShell installer](/docs/en/setup#install-claude-code)** instead of npm. It installs a binary rather than a `.ps1` script.

### `The process cannot access the file` during Windows install

If the PowerShell installer fails with `Failed to download binary: The process cannot access the file ... because it is being used by another process`, the installer couldn't write to `%USERPROFILE%\.claude\downloads`. This usually means a previous install attempt is still running, or antivirus software is scanning a partially downloaded binary in that folder.

Close any other PowerShell windows running the installer and wait for antivirus scans to release the file. Then delete the downloads folder and run the installer again:

```powershell theme={null}
Remove-Item -Recurse -Force "$env:USERPROFILE\.claude\downloads"
irm https://claude.ai/install.ps1 | iex
```

### `claude.exe` missing after an update on Windows

If you see `'claude' is not recognized` or `Couldn't start C:\Users\you\.local\bin\claude.exe` right after Claude Code updated on Windows, check whether `%USERPROFILE%\.local\bin\claude.exe` still exists:

* **The file exists and you see "not recognized"**: see [Verify your PATH](#verify-your-path).
* **The file exists and you see "Couldn't start"**: follow the fix in the message.
* **The file is missing**: restore it from its backup.

If an update fails to move the new version into place and then fails to restore the old one, the directory keeps a backup but has no `claude.exe`. The backup's name begins with `claude.exe.old.` followed by a numeric timestamp.

Run the following in PowerShell to rename the newest backup back to `claude.exe`:

```powershell theme={null}
Get-ChildItem "$env:USERPROFILE\.local\bin\claude.exe.old.*" | Sort-Object Name | Select-Object -Last 1 | Rename-Item -NewName claude.exe
```

Then run `claude --version` to confirm the fix. A restored `claude.exe` prints a version number.

If there's no `claude.exe.old.*` file, or `claude` still fails after the rename, reinstall instead:

```powershell theme={null}
irm https://claude.ai/install.ps1 | iex
```

Before v2.1.281, Claude Code could delete the backup while `claude.exe` was still missing.

### Install killed on low-memory Linux servers

A `Killed` message during install usually means the Linux out-of-memory (OOM) killer terminated the `claude install` step because the system ran out of free memory. This is common on small VPS and cloud instances. The install script reports the cause and exits with code 137. In this example, the line number and process ID vary by release and run:

```text theme={null}
Setting up Claude Code...
bash: line 183: 34803 Killed    "$binary_path" install ${TARGET:+"$TARGET"}
Installation was killed before it could finish (exit code 137). This usually means the system ran out of memory.
Claude Code needs roughly 512MB of free memory to install. Free up memory, then run this script again.
```

**Solutions:**

1. **Add swap space** if your server has limited RAM. Swap uses disk space as overflow memory, letting the install complete even with low physical RAM.

   Create a 2 GB swap file and enable it:

   ```bash theme={null}
   sudo fallocate -l 2G /swapfile
   sudo chmod 600 /swapfile
   sudo mkswap /swapfile
   sudo swapon /swapfile
   ```

   Then retry the installation:

   ```bash theme={null}
   curl -fsSL https://claude.ai/install.sh | bash
   ```

2. **Close other processes** to free memory before installing.

3. **Use a larger instance** if possible. Claude Code requires at least 4 GB of RAM.

### Installation was killed before it could finish

The install script reports when the `claude install` step is terminated by a signal. On Linux, exit code 137 means the process received SIGKILL, and on a low-memory host that's usually the kernel out-of-memory (OOM) killer. The script prints this explanation and exits with code 137:

```text theme={null}
Installation was killed before it could finish (exit code 137). This usually means the system ran out of memory.
Claude Code needs roughly 512MB of free memory to install. Free up memory, then run this script again.
```

For any other fatal signal, and for exit code 137 on macOS, the script prints `Installation was killed before it could finish (exit code <N>)` with the actual exit code and omits the out-of-memory explanation. The message comes from the install script macOS and Linux use, which also covers installs inside WSL; the native Windows install scripts never print it. Before v2.1.200, the script exited with only the shell's bare `Killed` line.

**What to do for each exit code:**

* **137 on Linux**: stop other processes to free memory, then rerun the installer. You can also add swap space or move to a larger instance; see [Install killed on low-memory Linux servers](#install-killed-on-low-memory-linux-servers) for the swap-file commands.
* **134 on macOS**: see [`dyld: cannot load` on macOS](#dyld-cannot-load-on-macos).
* **132**: see [`Illegal instruction`](#illegal-instruction).
* **129, 130, or 143**: something interrupted the install, such as a closed terminal. Run the install command again.
* **137 on macOS, 134 on Linux, or any other code**: [open a GitHub issue](https://github.com/anthropics/claude-code/issues) with your operating system and the full installer output.

### Install hangs in Docker

**Solutions:**

1. **Set a working directory** before running the installer:
   ```dockerfile theme={null}
   WORKDIR /tmp
   RUN curl -fsSL https://claude.ai/install.sh | bash
   ```

2. **Give Docker more memory** if using Docker Desktop. Build containers share the memory allocated to the Docker Desktop virtual machine, so open **Settings > Resources** in Docker Desktop, raise the memory limit, and rerun the build.

### `Raw mode is not supported` during install

When your organization's [server-managed settings](/docs/en/server-managed-settings) include changes that need [security approval](/docs/en/server-managed-settings#security-approval-dialogs), Claude Code versions before 2.1.246 try to show the approval dialog during `claude install`. The dialog needs a terminal on stdin. When the installer runs `claude install` from a pipe, as `curl -fsSL https://claude.ai/install.sh | bash` does, stdin is the pipe rather than a terminal, so the install fails with an error containing `Raw mode is not supported`.

Claude Code v2.1.246 and later don't show the dialog during `claude install` or `claude update`. The command runs with the settings you last approved, and Claude Code shows the dialog in your next interactive session. If your organization's startup configuration [waits for the settings fetch](/docs/en/server-managed-settings#enforce-fail-closed-startup), such as when it sets `forceRemoteSettingsRefresh`, the dialog still appears during these commands, and an install run from a pipe still fails.

In every other configuration, rerunning the installer gets past this error, because the script runs the latest release's `install` command even when you ask it to install an older version. Rerun the command for your platform:

> [tab] macOS/Linux
>
> ```bash theme={null}
> curl -fsSL https://claude.ai/install.sh | bash
> ```

> [tab] Windows PowerShell
>
> ```powershell theme={null}
> irm https://claude.ai/install.ps1 | iex
> ```

`claude --version` prints the version the rerun installed.

### `claude update` or `claude doctor` hangs

`claude update` and `claude doctor` scan these shell configuration files for an outdated `claude` alias:

* `~/.zshrc`, or `$ZDOTDIR/.zshrc` if you set `ZDOTDIR`
* `~/.bashrc`
* `~/.config/fish/config.fish`
* On macOS, the first of `~/.bash_profile`, `~/.bash_login`, or `~/.profile` that exists

Before v2.1.214, a directory at one of those paths made both commands hang and left the System diagnostics section of `/status` blank. `claude doctor` hung with no output; `claude update` hung right after printing `Checking for updates`.

If you hit the hang on an earlier version, find the directory:

```bash theme={null}
ls -ld ~/.zshrc ~/.bashrc ~/.bash_profile ~/.bash_login ~/.profile ~/.config/fish/config.fish
```

In this command's output, a line starting with `d` marks that path as a directory. A `No such file or directory` line means nothing exists at that path and isn't the cause.

Move the directory aside, or update to v2.1.214 or later. Since `claude update` hangs on the affected versions, update by rerunning the [install script](/docs/en/setup#install-claude-code) instead.

### Claude Desktop overrides the `claude` command on Windows

If you installed an older version of Claude Desktop, it may register a `Claude.exe` in the `WindowsApps` directory that takes PATH priority over Claude Code CLI. Running `claude` opens the Desktop app instead of the CLI.

Update Claude Desktop to the latest version to fix this issue.

### Claude Code on Windows requires either Git for Windows (for bash) or PowerShell

Git for Windows is optional. Claude Code uses the [PowerShell tool](/docs/en/tools-reference#powershell-tool) when Git Bash is absent, so this error means neither shell was found.

**To use PowerShell**, install [PowerShell 7](https://aka.ms/powershell), which provides `pwsh`.

**To install Git for Windows instead**, download it from [git-scm.com/downloads/win](https://git-scm.com/downloads/win). During setup, select "Add to PATH." Restart your terminal after installing. Installing it enables the Bash tool, useful when working with Bash-based scripts and tooling.

**If Git is already installed** but Claude Code can't find it, compare its location against the places Claude Code checks. When `CLAUDE_CODE_GIT_BASH_PATH` isn't set, Claude Code looks for `bash.exe` in this order:

1. The default install locations `C:\Program Files\Git` and `C:\Program Files (x86)\Git`.
2. The `git` on your `PATH`, using the `bin\bash.exe` from that Git installation.

In step 2, Claude Code skips a `git` that sits in the folder you launched Claude Code from, or below it in a path that contains `node_modules` or a virtual-environment folder such as `.venv` or `env`, for example `C:\dev\env\myproject\Git` when you launched from `C:\dev\env\myproject`. This keeps Claude Code from running an executable that a project placed there. If your Git is in a location like that, point `CLAUDE_CODE_GIT_BASH_PATH` at it.

**To point Claude Code at a specific Git installation**, find it by running `where.exe git` in PowerShell, then set the `bin\bash.exe` path from that installation as `CLAUDE_CODE_GIT_BASH_PATH` in your [settings.json file](/docs/en/settings):

```json theme={null}
{
  "env": {
    "CLAUDE_CODE_GIT_BASH_PATH": "C:\\Program Files\\Git\\bin\\bash.exe"
  }
}
```

**If `CLAUDE_CODE_GIT_BASH_PATH` is set to the correct path and the file exists** but Claude Code still doesn't use it, check the file's name first. Claude Code accepts only a file named `bash.exe`, `sh.exe`, `bash`, or `sh`; with any other name, such as Git for Windows' `git-bash.exe` launcher, it ignores the variable and auto-detects Git Bash as if it were unset, logging a warning visible with `--debug`. A path that doesn't exist gets the same fallback and warning. Before v2.1.219, Claude Code used any existing file as the shell without checking its name, and exited at startup with `Claude Code was unable to find CLAUDE_CODE_GIT_BASH_PATH path` when the path didn't exist.

If the file's name is right, endpoint security software such as AppLocker, Group Policy software restriction policies, or EDR agents may be interfering. Ask your IT team to allowlist `claude.exe` and the processes it spawns, including `cmd.exe` and `bash.exe`, in your endpoint protection policy.

### Claude Code does not support 32-bit Windows

Windows includes two PowerShell entries in the Start menu: `Windows PowerShell` and `Windows PowerShell (x86)`. The x86 entry runs as a 32-bit process and triggers this error even on a 64-bit machine. To check which case you're in, run this in the same window that produced the error:

```powershell theme={null}
[Environment]::Is64BitOperatingSystem
```

If this prints `True`, your operating system is fine. Close the window, open `Windows PowerShell` without the x86 suffix, and run the install command again.

If this prints `False`, you are on a 32-bit edition of Windows. Claude Code requires a 64-bit operating system. See the [system requirements](/docs/en/setup#system-requirements).

### Linux musl or glibc binary mismatch

If you see errors about missing shared libraries like `ld-linux-x86-64.so.2` or `ld-linux-aarch64.so.1` after installation, the installer may have downloaded the wrong binary variant for your system.

```text theme={null}
Error loading shared library ld-linux-x86-64.so.2: No such file or directory
```

**Solutions:**

1. **Check which libc your system uses**:
   ```bash theme={null}
   ldd --version 2>&1 | head -1
   ```
   Output mentioning `GNU libc` or `GLIBC` means glibc. Output mentioning `musl` means musl.

2. **If you're on glibc but got the musl binary**, remove the installation and reinstall. You can also manually download the correct binary using the manifest at `https://downloads.claude.ai/claude-code-releases/{VERSION}/manifest.json`. File a [GitHub issue](https://github.com/anthropics/claude-code/issues) with the output of `ldd --version` and `ls /lib/libc.musl*`.

3. **If you're on musl but got the glibc binary**, [remove the installation](/docs/en/setup#uninstall-claude-code). On Alpine Linux, first install the packages that [Alpine Linux setup](/docs/en/setup#alpine-linux-and-musl-based-distributions) names. Then run the [install command](/docs/en/setup#install-claude-code), which installs the musl binary.

### `Illegal instruction`

If running `claude` or the installer prints `Illegal instruction`, the native binary uses CPU instructions your processor doesn't support. Check which cause applies:

* **Architecture mismatch.** The installer downloaded the wrong binary, for example x86 on an ARM server. Check with `uname -m` on macOS or Linux, or `$env:PROCESSOR_ARCHITECTURE` in PowerShell. If the result doesn't match the binary you received, [file a GitHub issue](https://github.com/anthropics/claude-code/issues) with the output.
* **Missing instruction set.** On x64 Linux, the binary requires SSE4.2. Older processors lack it, and virtual machines can hide it from the guest. If `grep -m1 -ow sse4_2 /proc/cpuinfo` prints nothing, SSE4.2 is missing.

There is no native-binary workaround; track [issue #50384](https://github.com/anthropics/claude-code/issues/50384) for status, and include your CPU model from `grep -m1 "model name" /proc/cpuinfo` on Linux or `sysctl -n machdep.cpu.brand_string` on macOS when reporting.

Alternative install methods download the same native binary and won't resolve either cause.

### `dyld: cannot load` on macOS

If you see `dyld: Symbol not found`, `dyld: cannot load`, or `Abort trap: 6` during installation, the binary is incompatible with your macOS version or hardware.

A `Symbol not found` error that references `libicucore` means your macOS version is older than the binary supports:

```text theme={null}
dyld: Symbol not found: _ubrk_clone
  Referenced from: claude-darwin-x64 (which was built for Mac OS X 13.0)
  Expected in: /usr/lib/libicucore.A.dylib
```

The loader can instead reject the binary's load commands, which also means your macOS version is too old:

```text theme={null}
dyld: cannot load 'claude-2.1.42-darwin-x64' (load command 0x80000034 is unknown)
Abort trap: 6
```

**Solutions:**

1. **Check your macOS version**: Claude Code requires macOS 13.0 or later. Open the Apple menu and select About This Mac to check your version.

2. **Update macOS** if you're on an older version. Alternative install methods like Homebrew download the same binary and won't resolve this error.

### `Bus error` while a session is running

If a running session exits and your shell prints `Bus error`, one cause is that Claude Code could no longer read its own executable file from disk. For example, the file was truncated, or deleted on network storage, while the session ran.

Before the shell's message, Claude Code's runtime can print a crash report that includes `panic(main thread): Bus error at address` and `oh no: Bun has crashed. This indicates a bug in Bun, not your code.` When the executable became unreadable, the crash comes from the unreadable file, not from a bug in Bun. The report can also be missing, if the runtime couldn't read the code that prints it either.

Start a new session to continue. If Claude Code is installed on network storage, follow [Install on network storage](/docs/en/setup#install-on-network-storage) so upgrades don't remove a binary that running sessions still need.

### `Exec format error` on WSL1

If running `claude` in WSL prints `cannot execute binary file: Exec format error`, you're on WSL1 and hitting a known native-binary regression tracked in [issue #38788](https://github.com/anthropics/claude-code/issues/38788). The binary's program headers changed in a way WSL1's loader can't handle.

The cleanest fix is to convert your distribution to WSL2 from PowerShell:

```powershell theme={null}
wsl --set-version <DistroName> 2
```

If you need to stay on WSL1, invoke the binary through the dynamic linker. Add this function to `~/.bashrc` inside WSL, replacing the path if your home directory differs:

```bash theme={null}
claude() {
  /lib64/ld-linux-x86-64.so.2 "$(readlink -f "$HOME/.local/bin/claude")" "$@"
}
```

Then run `source ~/.bashrc` and retry `claude`.

### npm install errors in WSL

These issues apply if you installed Claude Code with `npm install -g` inside WSL. If you used the [native installer](/docs/en/setup), skip this section. On npm 12, install as [Fix an npm 12 install](#fix-an-npm-12-install) describes.

**OS or platform detection issues.** If npm reports a platform mismatch during install, run `npm config set os linux` first, then install with `npm install -g @anthropic-ai/claude-code@latest --force`. Do not use `sudo`.

**`exec: node: not found` when running `claude`.** Your WSL environment is likely using the Windows installation of Node.js. Confirm with `which npm` and `which node`: paths starting with `/mnt/c/` are Windows binaries, while Linux paths start with `/usr/`. To fix this, install Node via your Linux distribution's package manager or via [`nvm`](https://github.com/nvm-sh/nvm).

**nvm version conflicts.** If you have nvm installed in both WSL and Windows, switching Node versions in WSL may break because WSL imports the Windows PATH by default and the Windows nvm takes priority. The most common cause is that nvm isn't loaded in your shell. Add the nvm loader to `~/.bashrc` or `~/.zshrc`:

```bash theme={null}
export NVM_DIR="$HOME/.nvm"
[ -s "$NVM_DIR/nvm.sh" ] && \. "$NVM_DIR/nvm.sh"
[ -s "$NVM_DIR/bash_completion" ] && \. "$NVM_DIR/bash_completion"
```

Or load it in your current session:

```bash theme={null}
source ~/.nvm/nvm.sh
```

If nvm is loaded but Windows paths still take priority, prepend your Linux Node path explicitly:

```bash theme={null}
export PATH="$HOME/.nvm/versions/node/$(node -v)/bin:$PATH"
```

> [!WARNING]
>
> Avoid disabling Windows PATH importing via `appendWindowsPath = false` as this breaks the ability to call Windows executables from WSL. Similarly, avoid uninstalling Node.js from Windows if you use it for Windows development.

### Permission errors during installation

If the native installer fails with permission errors, the target directory may not be writable. See [Check directory permissions](#check-directory-permissions).

If you previously installed with npm and are hitting npm-specific permission errors, switch to the native installer:

```bash theme={null}
curl -fsSL https://claude.ai/install.sh | bash
```

If `claude --version` still prints the old version in a new terminal, see [Run the native version when you can't uninstall the npm one](#npm-version-still-starts).

### Native binary not found after npm install

The `@anthropic-ai/claude-code` npm package downloads the native binary as a per-platform optional dependency, such as `@anthropic-ai/claude-code-darwin-arm64`. `claude` is a placeholder script until the `@anthropic-ai/claude-code` package's postinstall step runs and replaces the placeholder with that binary. If either the download or the postinstall step is skipped, the placeholder stays in place, and running `claude` on macOS and Linux prints:

```text theme={null}
Error: claude native binary not installed.

Claude Code's install script didn't run, or the binary wasn't downloaded.
npm 12 and later skip install scripts by default. If your organization
restricts install scripts, ask before you run these commands.

For a global npm install, close Claude Code and reinstall the latest version:
  npm i -g @anthropic-ai/claude-code --allow-scripts=@anthropic-ai/claude-code

With ignore-scripts on, run the script yourself:
  node "$(npm root -g)/@anthropic-ai/claude-code/install.cjs"

For a local install, run this in the folder you installed to:
  node node_modules/@anthropic-ai/claude-code/install.cjs

To fix future updates too, or for pnpm and --omit=optional, see:
  https://code.claude.com/docs/en/troubleshoot-install#native-binary-not-found-after-npm-install
```

On Windows, `bin/claude.exe` is that same shell-script placeholder rather than a real executable, so PowerShell and CMD report that they can't run the file instead of printing this message.

Check the following causes:

* **npm 12 skips the postinstall step by default.** When you install or update Claude Code with npm 12, npm still finishes the install without running the step. See [Fix an npm 12 install](#fix-an-npm-12-install).
* **Optional dependencies are disabled.** Remove `--omit=optional` from your npm install command, `--no-optional` from pnpm, or `--ignore-optional` from yarn, and check that `.npmrc` does not set `optional=false`. Then reinstall. The native binary is delivered only as an optional dependency, so there is no JavaScript fallback if it is skipped, and running `install.cjs` again can't place a binary that was never downloaded.
* **Install scripts are disabled.** `--ignore-scripts` and some pnpm configurations skip the postinstall step but still download the platform package. Run `node node_modules/@anthropic-ai/claude-code/install.cjs`, adjusting the path for a global install, or reinstall without the flag.

  If postinstall can't run in your environment at all, `node node_modules/@anthropic-ai/claude-code/cli-wrapper.cjs` finds the downloaded package and launches it, at the cost of an extra Node process on each start. If the wrapper prints `Could not find native binary package` instead, the platform package was never downloaded, so fix the optional-dependencies cause above first.
* **Unsupported platform.** Prebuilt binaries are published for `darwin-arm64`, `darwin-x64`, `linux-x64`, `linux-arm64`, `linux-x64-musl`, `linux-arm64-musl`, `win32-x64`, and `win32-arm64`. Claude Code does not ship a binary for other platforms; see the [system requirements](/docs/en/setup#system-requirements). On FreeBSD, the installer reports the platform as unsupported. Before v2.1.205, it treated FreeBSD as Linux and downloaded a binary that couldn't run.
* **Corporate npm mirror is missing the platform packages.** Ensure your registry mirrors all eight `@anthropic-ai/claude-code-*` platform packages in addition to the meta package.

#### Fix an npm 12 install

If `claude` prints `Error: claude native binary not installed.` after an npm install or update, or on Windows the shell can't run it, run `npm --version`. A version starting with `12` means that, unless your npm config allows it, npm skipped Claude Code's postinstall step, which puts the binary in place. For any other version, check the [other causes](#native-binary-not-found-after-npm-install).

To fix an npm 12 install, switch to the native installer or allow the step:

* **Switch to the native installer**: [install with the native installer](/docs/en/setup#install-claude-code), then [uninstall the npm package](/docs/en/setup#uninstall-with-npm). Updates then don't use npm, so the error doesn't come back.
* **Stay on npm**: for a global npm install, add Claude Code to `allow-scripts` in your user npm config. npm then runs Claude Code's install scripts on every later install and update, and in project installs whose `package.json` sets no `allowScripts`.

  Use the native installer for a local install in `~/.claude/local`. Also use it if your `package.json` scripts call `npm install` and you run them with pnpm 9, pnpm 10, Yarn 1 or another tool that passes them this setting. On npm 12.1 and later, those installs can fail with `EALLOWSCRIPTS` once the setting is saved.

  1. If `npm --version` printed 12.0.x, update npm to 12.1 or later, for example with `npm install -g npm@latest`. On 12.0.x, project installs that an `npx` tool or an `npm run` script starts can fail with `EALLOWSCRIPTS` once the setting is saved.

  2. Run `npm config get allow-scripts` and note any packages it lists, because the next command replaces the whole value. Save the setting with those packages inside the quotes, as in `"allow-scripts=@anthropic-ai/claude-code,<package>"`:

     ```bash theme={null}
     npm config set "allow-scripts=@anthropic-ai/claude-code" --location=user
     ```

  3. Reinstall:

     ```bash theme={null}
     npm install -g @anthropic-ai/claude-code@latest
     ```

     If this or step 1 fails with `EACCES`, switch to the native installer instead of rerunning it with `sudo`. Claude Code runs npm without `sudo` when it updates itself, so automatic updates would fail the same way.

  4. If `claude --version` doesn't print a version number, check the [other causes](#native-binary-not-found-after-npm-install).

  To undo, set the list again without `@anthropic-ai/claude-code`, or remove the whole list with `npm config delete allow-scripts --location=user`. On npm 12, the error then returns after your next update.

### npm `ENOTEMPTY` error during update or reinstall

When you run `npm install -g @anthropic-ai/claude-code@latest` over an existing installation, npm can fail while moving the old package directory aside:

```text theme={null}
npm error code ENOTEMPTY
npm error syscall rename
npm error path /home/you/.nvm/versions/node/v22.13.1/lib/node_modules/@anthropic-ai/claude-code
npm error dest /home/you/.nvm/versions/node/v22.13.1/lib/node_modules/@anthropic-ai/.claude-code-tVWAnUUt
npm error errno -39
npm error ENOTEMPTY: directory not empty, rename '...'
```

The `npm error path` line names the directory npm couldn't move. Delete that directory and any leftover `.claude-code-*` directories next to it, which earlier interrupted runs can leave behind. The commands below find your global package directory with `npm root -g`; if the directory the `npm error path` line names is not under the directory `npm root -g` prints, for example because you switched Node versions with nvm, delete the directories the error names instead:

> [tab] macOS/Linux
>
> ```bash theme={null}
> rm -rf "$(npm root -g)/@anthropic-ai/claude-code"
> ```
>
> Then remove any leftover temp directories. If Zsh prints `no matches found`, there were none to remove:
>
> ```bash theme={null}
> rm -rf "$(npm root -g)/@anthropic-ai/.claude-code-"*
> ```

> [tab] Windows PowerShell
>
> ```powershell theme={null}
> Remove-Item -Recurse -Force "$(npm root -g)/@anthropic-ai/claude-code", "$(npm root -g)/@anthropic-ai/.claude-code-*"
> ```

Then reinstall. On npm 12, follow [Fix an npm 12 install](#fix-an-npm-12-install). Otherwise, run:

```bash theme={null}
npm install -g @anthropic-ai/claude-code@latest
```

Confirm with `claude --version`, which prints a version number such as `2.1.211 (Claude Code)`.

## Login and authentication

These sections address login failures, OAuth errors, and token issues.

### Reset your login

When login fails and the cause isn't clear, a clean re-authentication resolves most cases:

1. Run `/logout` to sign out completely
2. Close Claude Code
3. Restart with `claude` and complete the authentication process again

If the browser doesn't open automatically during login, press `c` to copy the OAuth URL to your clipboard, then paste it into a browser manually. This also works when the URL wraps across lines in a narrow or SSH terminal and can't be clicked directly.

### That doesn't look like the full code

If you see `That doesn't look like the full code`, copy the whole login code from the browser, including the `#` in the middle, and paste it again.

If you see `OAuth error: Invalid code. Please make sure the full code was copied`, the login code expired or was truncated during copy-paste.

**Solutions:**

* Press Enter to retry and complete the login quickly after the browser opens
* Type `c` to copy the full URL if the browser doesn't open automatically
* If using a remote/SSH session, the browser may open on the wrong machine. Copy the URL displayed in the terminal and open it in your local browser instead.

### 403 Forbidden after login

If you see `API Error: 403 Request not allowed` after logging in:

* **Claude Pro/Max/Ultra users**: verify your subscription is active at [claude.ai/settings](https://claude.ai/settings)
* **Anthropic Console users**: confirm your account has the "Claude Code" or "Developer" role. Admins assign this on the Console's Members page at [platform.claude.com/settings/members](https://platform.claude.com/settings/members).
* **Behind a proxy**: corporate proxies can interfere with API requests. See [network configuration](/docs/en/network-config) for proxy setup.

### Claude Code access has not been granted for this account

If the sign-in page shows `Authorization failed` with the message `Claude Code access has not been granted for this account. Contact your administrator.` after you log in from Claude Code, your Claude Enterprise organization has set your role to Custom and none of the [custom roles](https://support.claude.com/en/articles/13930452) assigned to your groups grants Claude Code. On the Custom role, you get access only from those custom roles, so nothing you change in Claude Code resolves this error.

To get access:

1. Ask an Owner of your Claude organization to assign a custom role that grants Claude Code access to one of your groups, or to change your role from Custom to a standard role such as User. Owners manage roles in the organization's [role settings](https://claude.ai/admin-settings/roles).
2. After the Owner makes the change, run `claude` and log in again.

### This organization has been disabled with an active subscription

The API rejected the request because the credential Claude Code sent belongs to a disabled organization. That credential can be an API key that overrides your subscription login. To find and replace it, see [This organization has been disabled](/docs/en/errors#this-organization-has-been-disabled) in the error reference.

### OAuth login fails in WSL2, SSH, or containers

If no browser opens, or the browser signs you in and then shows a connection error for a `localhost` address, you can finish signing in without fixing either problem. Sign in through the separate login URL that the terminal shows above its paste prompt instead:

1. At the interactive login prompt, press `c` to copy the URL, or select it in the terminal. With `claude auth login`, copy the URL that it prints.
2. Open the URL in a browser on your local machine and sign in. The browser then shows a code instead of returning to `localhost`.
3. Paste that code into the terminal at the prompt that begins `Paste code here`.

If pasting the code into the interactive prompt does nothing, your terminal's paste binding likely isn't reaching the input field. Try your terminal's alternate paste shortcut, often right-click or Shift+Insert in Windows Terminal, or use `claude auth login` instead, which reads the pasted code from standard input:

```bash theme={null}
claude auth login
```

This fallback also applies on native Windows or any terminal where pasting into the interactive prompt fails.

On WSL2, if no browser opened, you can also let Claude Code open your Windows browser next time by setting the `BROWSER` environment variable to that browser's path:

```bash theme={null}
export BROWSER="/mnt/c/Program Files/Google/Chrome/Application/chrome.exe"
claude
```

### Not logged in or token expired

If Claude Code prompts you to log in again after a session, your OAuth token may have expired.

Run `/login` to re-authenticate. If this happens frequently, check that your system clock is accurate, as token validation depends on correct timestamps.

If you keep seeing `Login expired`, check what else uses your saved login:

* **Copied login**: if you copied your saved login, such as the [`.credentials.json` file](/docs/en/authentication#credential-management), to another machine, run `/login` on each machine and don't copy it again.
* **Another program**: if you run a program other than Claude Code that can use your saved login, such as a tool that shows your usage, quit it and run `/login`. If the logouts stop, keep that program from starting again.

Parallel sessions on one machine share a saved login and coordinate its renewal so that only one process refreshes the token at a time. For what the other sessions do after you sign in again in one of them, see [Not logged in](/docs/en/errors#not-logged-in).

Before v2.1.211, waking the machine from sleep could cause two sessions to renew with the same token, which revoked the saved login and prompted every open session to log in again at once.

On macOS, Claude Code saves credentials to the login Keychain. When the Keychain rejects the write, such as when it's locked in an SSH session or its password is out of sync with your account password, Claude Code saves your login to the plaintext `~/.claude/.credentials.json` file instead. A Console login that creates an API key fails until the Keychain is writable again.

To make the Keychain writable again and move your login back into the encrypted Keychain, follow these steps:

**1. Check Keychain access**

In the shell you run Claude Code from, run `claude doctor` and look for a warning that starts with `macOS Keychain is not writable`. What the report shows decides your next step:

* **No such warning**: skip to the last step
* **A warning whose fix says `Unlocking the Keychain won't help`**: follow that fix. If that shell is sandboxed, restart these steps outside the sandbox to move your login back
* **A warning with another fix**: go on to the next step

**2. Unlock the Keychain**

Run this command to unlock the login Keychain:

```bash theme={null}
security unlock-keychain ~/Library/Keychains/login.keychain-db
```

Enter your Keychain password when the command asks for it, then run `claude doctor` again. When the unlock worked, the report no longer lists the Keychain warning.

**3. Resync the Keychain password if unlocking doesn't help**

Open Keychain Access, select the `login` keychain, and choose **Edit > Change Password for Keychain "login"** to resync it with your account password. Then run `claude doctor` again. Go on to the next step once the report no longer lists the Keychain warning.

**4. Log out and back in**

> [!WARNING]
>
> When you log out, Claude Code removes credentials such as your login, saved MCP server logins, and plugin secrets from both the Keychain and the plaintext file.

Once the Keychain is writable again, run `/logout`, then run `claude` and log in again to store your login in the Keychain. Afterward, re-authorize your MCP servers and re-enter plugin secrets.

#### Login fails on a network home directory

When a request fails with `API Error: 401` and your [configuration directory](/docs/en/claude-directory) is on a network filesystem, check whether that filesystem or your quota on it is full. With no room left, Claude Code can't save a new or renewed login to the plaintext [`.credentials.json` file](/docs/en/authentication#credential-management).

**1. Make room on the filesystem**

Delete files you no longer need on the filesystem that holds `~/.claude`, or the directory you set in [`CLAUDE_CONFIG_DIR`](/docs/en/env-vars).

**2. Sign in again**

Run `/login` at the Claude Code prompt or `claude auth login` in your shell.

Before v2.1.318, when Claude Code saved the login file on a full network filesystem, it could replace a still-valid stored login with an empty file. Later commands then reported `Not logged in`.

### Bedrock, Agent Platform, or Foundry credentials not loading

If you configured Claude Code to use a cloud provider and see `Could not load credentials from any providers` on Amazon Bedrock, `Could not load the default credentials` on Google Cloud's Agent Platform, or `ChainedTokenCredential authentication failed` on Microsoft Foundry, your cloud provider CLI is likely not authenticated in the current shell.

For Amazon Bedrock, confirm your AWS credentials are valid:

```bash theme={null}
aws sts get-caller-identity
```

For Google Cloud's Agent Platform, confirm `ANTHROPIC_VERTEX_PROJECT_ID` and `CLOUD_ML_REGION` are set in your shell, then set application default credentials:

```bash theme={null}
gcloud auth application-default login
```

For Microsoft Foundry, confirm `ANTHROPIC_FOUNDRY_API_KEY` is set, or sign in with the Azure CLI so the default credential chain can find your account:

```bash theme={null}
az login
```

If credentials work in your terminal but not in the VS Code or JetBrains extension, the IDE process likely didn't inherit your shell environment. Set the provider environment variables in the IDE's own settings, or launch the IDE from a terminal where they're already exported.

See [Amazon Bedrock](/docs/en/amazon-bedrock), [Google Cloud's Agent Platform](/docs/en/google-vertex-ai), or [Microsoft Foundry](/docs/en/microsoft-foundry) for full provider setup.

## Still stuck

If none of the above resolves your issue:

1. Check the [GitHub repository](https://github.com/anthropics/claude-code/issues) for known issues, or open a new one with your operating system, the install command you ran, and the full error output
2. If `claude --version` works but something else is wrong, run `claude doctor` for an automated diagnostic report
3. If you can start a session, use `/feedback` inside Claude Code to report the problem
4. If the problem is with your account rather than the install, such as a login loop, a subscription that isn't recognized, or a disabled organization, contact Anthropic support. See [How to get support](https://support.claude.com/en/articles/9015913-how-to-get-support) for the steps.