# Troubleshooting
Source: https://code.claude.com/docs/en/troubleshooting

Fix high CPU or memory usage, hangs, auto-compact thrashing, and search problems in Claude Code, and find the right page for other issues.

This page covers performance, stability, and search problems once Claude Code is running.

The following table shows which page covers other issues:

| Symptom | Go to |
| :- | :- |
| `command not found`, install fails, PATH issues, `EACCES`, TLS errors | [Troubleshoot installation and login](/docs/en/troubleshoot-install) |
| Update or install download fails with `The connection dropped while downloading the update` or `aborted` | [Troubleshoot installation and login](/docs/en/troubleshoot-install#the-connection-dropped-while-downloading-the-update) |
| Update or install fails with `Release verification failed for Claude Code` | [Troubleshoot installation and login](/docs/en/troubleshoot-install#release-verification-failed) |
| Session footer shows `Auto-update failed · Run claude doctor` in red | [Troubleshoot installation and login](/docs/en/troubleshoot-install#auto-update-failed) |
| Login loops, OAuth errors, `403 Forbidden`, "organization disabled", Amazon Bedrock, Google Cloud's Agent Platform, or Microsoft Foundry credentials | [Troubleshoot installation and login](/docs/en/troubleshoot-install#login-and-authentication) |
| Settings not applying, hooks not firing, MCP servers not loading | [Debug your configuration](/docs/en/debug-your-config) |
| Session started in auto mode, or Claude edits files and runs commands without asking | [Which mode a session starts in](/docs/en/permission-modes#which-mode-a-session-starts-in) |
| After you update Claude Code or the Agent SDK, tool calls are denied in `claude -p` or SDK runs that don't pass `--permission-mode`, `permissionMode`, or `permission_mode` | [Tool calls denied in `claude -p` and Agent SDK runs](/docs/en/permission-modes#which-mode-a-non-interactive-run-starts-in) |
| `API Error: 5xx`, `529 Overloaded`, `429`, request validation errors | [Error reference](/docs/en/errors) |
| `model not found` or `you may not have access to it` | [Error reference](/docs/en/errors#theres-an-issue-with-the-selected-model) |
| A command Claude runs fails with `Disk full:`, `Disk quota used up:`, `Nearly out of inodes:`, `disk quota is used up (EDQUOT)`, `Your disk quota is full`, `is full (ENOSPC)`, or `Command output was lost` | [Error reference](/docs/en/errors#disk-quota-or-temp-filesystem-is-full) |
| VS Code extension not connecting or detecting Claude | [VS Code integration](/docs/en/vs-code-troubleshooting#fix-common-issues) |
| `Claude Code process exited with code 1` in VS Code or an SDK app | [Error reference](/docs/en/errors#claude-code-process-exited-with-code-n) |
| JetBrains plugin or IDE not detected | [JetBrains integration](/docs/en/jetbrains#troubleshooting) |
| High CPU or memory, slow responses, hangs, search not finding files | [Performance and stability](#performance-and-stability) below |

If you're not sure which applies, run `/doctor` inside Claude Code for an automated check of your installation, settings, extensions, and context usage; it proposes fixes it can apply after you confirm. If `claude` won't start at all, run `claude doctor` from your shell instead. Run `/mcp` to check MCP server status.

## Performance and stability

These sections cover issues related to resource usage, responsiveness, and search behavior.

### High CPU or memory usage

Claude Code is designed to work with most development environments, but may consume significant resources when processing large codebases. If you're experiencing performance issues:

1. Use `/compact` regularly to reduce context size. If it returns `Not enough messages to compact.`, the conversation has too few turns to summarize; that can happen even with a full context when a single large paste filled it
2. Close and restart Claude Code between major tasks
3. Consider adding large build directories to your `.gitignore` file
4. Restart with [`claude --safe-mode`](/docs/en/cli-reference#cli-flags) to check whether a plugin, MCP server, or hook is the source. If usage drops, see [Debug your configuration](/docs/en/debug-your-config#test-against-a-clean-configuration) to find which one

If a session's heap memory passes 2.5GB, a critical memory usage warning appears. To free the memory, restart Claude Code and run [`claude --continue`](/docs/en/cli-reference#cli-flags) to resume the conversation in a fresh process.

Outside [fullscreen rendering](/docs/en/fullscreen), running `/compact` frees memory too. The warning disappears once memory use drops back below 2.5GB.

#### Capture a heap snapshot

If memory usage stays high after you compact and restart Claude Code, run `/heapdump` to find what's holding the memory. Type it in full, because it's [hidden from the command menu](/docs/en/commands#how-the-command-menu-matches-what-you-type).

The command writes two files to `~/Desktop`, or to your home directory if that folder doesn't exist:

* `<session-id>.heapsnapshot`: a JavaScript heap snapshot
* `<session-id>-diagnostics.json`: a memory breakdown

On Claude Code v2.1.359 or later, the snapshot omits message text. To see the text that's using the memory, make sure [Remote Control](/docs/en/remote-control) is off, then run `/heapdump --with-text` in a terminal session.

> [!WARNING]
>
> Don't share the `.heapsnapshot` file or attach it to a public issue. It includes names from your data, such as file names. If you add `--with-text` or use an earlier version, it also contains your full conversation and credentials.

The command also prints a summary in the conversation, showing the process's total memory, how much of it is in the JS heap, and how much sits outside the heap. The summary also lists any leak indicators, such as a high memory growth rate or an unusually high number of open handles. The summary says whether most memory is in the JS heap, which the snapshot captures, or in native memory, which it doesn't.

Report the output or investigate it yourself:

* **Report it**: open a [GitHub issue](https://github.com/anthropics/claude-code/issues) and attach only the `-diagnostics.json` file, which carries the statistics behind the printed summary and no conversation content or credentials
* **Investigate it yourself**: if the summary says most memory is JS heap, open the `.heapsnapshot` file in Chrome DevTools under Memory → Load and sort by retained size to see what's holding the memory

If the summary says most memory is native, the snapshot can't show it; include the summary's leak indicators in your report instead.

### Large tables are cut off in the terminal

A Markdown table with more than 200 rows renders its first 200 rows followed by a `… N more rows not shown` line. Only the display is capped: the full table stays in the conversation, and [`/copy`](/docs/en/commands) copies every row. For a table too large to read in the terminal, ask Claude to write it to a file instead. Before v2.1.208, Claude Code rendered every row, so resuming a session that contained a very large table could stall while it re-rendered.

### Auto-compaction stops with a thrashing error

If you see `Autocompact is thrashing: the context refilled to the limit...`, automatic compaction succeeded but the context immediately refilled to the limit several times in a row. One cause is a large file or tool output.

To recover:

1. Ask Claude to read the oversized file in smaller chunks, such as a specific line range or function, instead of the whole file
2. Run `/compact` with a focus that drops the large output, for example `/compact keep only the plan and the diff`
3. Move the large-file work to a [subagent](/docs/en/sub-agents) so it runs in a separate context window
4. Run `/autocompact` at the Claude Code prompt. If you see `auto (400k tokens)`, run `/autocompact 1M` to [raise the auto-compact window to 1M](/docs/en/model-config#compaction-near-400k-on-a-1m-model), then resend your prompt
5. Run `/clear` if the earlier conversation is no longer needed

If the error comes back after a `/clear`, run [`/context`](/docs/en/debug-your-config#see-what-loaded-into-context) and compare the `Messages` row with the rows above it:

* **`Messages` is the largest row**: a file or tool output in the new conversation is refilling the window, so work through steps 1 to 3 again
* **The other rows together are larger**: what loads at session start leaves too little room to work in, so [trim what loads at startup](/docs/en/errors#prompt-is-too-long)

### Command hangs or freezes

If Claude Code seems unresponsive:

1. Press Ctrl+C to attempt to cancel the current operation
2. If unresponsive, you may need to close the terminal and restart

Run `claude --resume` in the same directory to pick the session back up.

### Garbled or corrupted text in an editor's integrated terminal

If characters render as boxes, smears, or the wrong glyphs when running Claude Code in the VS Code, Cursor, or Devin Desktop integrated terminal, the terminal's GPU renderer is likely the cause. Run `/terminal-setup` inside Claude Code to set `terminal.integrated.gpuAcceleration` to `"off"`, or set it manually in your editor settings and reload the window. See [Terminal configuration](/docs/en/terminal-config) for the other settings `/terminal-setup` writes.

### Stray `>0q` at startup or `>4m` after exit

These characters, printed by terminals built on a VTE library older than 0.53, are the ends of two Claude Code control sequences. To stop the text, [update Claude Code](/docs/en/setup#update-claude-code) to v2.1.301 or later, which skips both sequences when it identifies such a terminal.

If the text remains, print the VTE version from the terminal's shell:

```bash theme={null}
echo $VTE_VERSION
```

On a VTE-based terminal, a result below `5300` means a library older than 0.53: update or replace the terminal to get VTE 0.53 or later. Otherwise, see [Get more help](#get-more-help).

### Mouse wheel scrolls one line at a time in fullscreen rendering

In [fullscreen rendering](/docs/en/fullscreen), Claude Code scrolls the conversation itself rather than leaving it to your terminal. If each wheel notch moves fewer lines than you want, run `/scroll-speed` to raise the number of lines per notch and save it, or set the `CLAUDE_CODE_SCROLL_SPEED` environment variable, except in the JetBrains IDE terminal, where Claude Code applies its own scroll handling and neither takes effect. See [Mouse wheel scrolling](/docs/en/fullscreen#mouse-wheel-scrolling) for the values each accepts.

To move faster without changing the speed, press `PgUp` and `PgDn` to scroll half a screen at a time. To use your terminal's native scrollback instead, run `/tui default` to switch to the classic renderer.

### Clipboard commands such as `pbcopy` fail inside the sandbox

When [sandboxing](/docs/en/sandboxing) is on, clipboard utilities such as `pbcopy`, `xclip`, and `wl-copy` can fail to reach the system clipboard from inside a sandboxed Bash command, leaving your clipboard unchanged after Claude pipes text to them.

To put Claude's output on your clipboard, ask Claude to print the content in its response, then run [`/copy`](/docs/en/commands). `/copy` writes to the clipboard from the Claude Code process itself rather than from a sandboxed command, so sandboxing doesn't block it. It can copy a single code block instead of the whole response, and it also writes what it copied to a file and prints the path, which gives you a fallback when the clipboard write doesn't reach your terminal, for example over SSH.

When Claude pipes text to one of these tools, adding `pbcopy *`, `wl-copy *`, or `xclip *` to [`excludedCommands`](/docs/en/settings-reference#sandbox-excludedcommands) doesn't take that call out of the sandbox on its own.

### Copied text doesn't reach your local clipboard over SSH

When Claude Code runs on a remote machine over SSH, it can't run a clipboard tool on your local machine. Outside tmux, when you select text in [fullscreen rendering](/docs/en/fullscreen) or run `/copy`, Claude Code sends the text to your terminal as an OSC 52 escape sequence instead. Your terminal decides whether to put it on your clipboard.

Some terminals don't act on OSC 52. iTerm2 ignores it until you turn on **Settings > General > Selection > Applications in terminal may access clipboard**, and macOS Terminal.app doesn't support it. Neither the `/copy` message nor the `sent N chars via OSC 52` notice confirms that the text arrived.

To get the text without OSC 52:

* Hold your terminal's native-selection key while you drag, then copy with your terminal's usual shortcut, such as `Cmd+C`. The key is `Fn` in Terminal.app and `Option` in iTerm2. [Keep native text selection](/docs/en/fullscreen#keep-native-text-selection) lists it for other terminals.
* Set [`CLAUDE_CODE_DISABLE_MOUSE=1`](/docs/en/env-vars) on the remote machine so your terminal handles selection for the whole session.

### Search and discovery issues

If the Search tool or `@file` mentions aren't finding files, the bundled `ripgrep` binary may not run on your system.

Install your platform's `ripgrep` package and tell Claude Code to use it instead:

> [tab] macOS
>
> ```bash theme={null}
> brew install ripgrep
> ```

> [tab] Ubuntu/Debian
>
> ```bash theme={null}
> sudo apt install ripgrep
> ```

> [tab] Alpine
>
> ```bash theme={null}
> apk add ripgrep
> ```
>
> `ripgrep` is in Alpine's community repository.

> [tab] Arch
>
> ```bash theme={null}
> pacman -S ripgrep
> ```

> [tab] Windows
>
> ```powershell theme={null}
> winget install BurntSushi.ripgrep.MSVC
> ```

Then set `USE_BUILTIN_RIPGREP` to `0`, either in your shell [environment](/docs/en/env-vars#set-variables-in-your-shell) or in the `env` block of your [`settings.json`](/docs/en/settings-reference#env):

```json theme={null}
{
  "env": {
    "USE_BUILTIN_RIPGREP": "0"
  }
}
```

To confirm the switch took effect, run `claude doctor` in your terminal and check that the Search line shows the path of your system ripgrep instead of `OK (bundled)`.

### Slow or incomplete search results on WSL

Disk read performance penalties when [working across file systems on WSL](https://learn.microsoft.com/en-us/windows/wsl/filesystems) may result in fewer-than-expected matches when using Claude Code on WSL.

**Solutions:**

1. **Submit more specific searches**: reduce the number of files searched by specifying directories or file types: "Search for JWT validation logic in the auth-service package" or "Find use of md5 hash in JS files".

2. **Move project to Linux filesystem**: if possible, ensure your project is located on the Linux filesystem (`/home/`) rather than the Windows filesystem (`/mnt/c/`).

3. **Use native Windows instead**: consider running Claude Code natively on Windows instead of through WSL, for better file system performance.

## Get more help

If you're experiencing issues not covered here:

1. Run `/doctor` for a setup checkup and `/mcp` to check MCP server status
2. Use the `/feedback` command within Claude Code to report problems directly to Anthropic
3. Check the [GitHub repository](https://github.com/anthropics/claude-code) for known issues
4. Ask Claude directly about its capabilities and features

For account, billing, or subscription problems, contact Anthropic support instead. See [How to get support](https://support.claude.com/en/articles/9015913-how-to-get-support) for the steps and who can reach a human agent on each plan.