# Find bugs with ultrareview
Source: https://code.claude.com/docs/en/ultrareview

Run a deep, multi-agent code review in the cloud with /code-review ultra to find and verify bugs before you merge.

> [!NOTE]
>
> Ultrareview is a research preview feature. The feature, pricing, and availability may change based on feedback. The command is `/code-review ultra`. When ultrareview is available to your account, `/ultrareview` is an alias.

Ultrareview is a deep code review that runs as a [cloud session](/docs/en/claude-code-on-the-web) on Anthropic's infrastructure. When you run `/code-review ultra`, Claude Code launches a fleet of reviewer agents in a cloud sandbox to find bugs in your branch or pull request.

Compared to a local `/code-review`, ultrareview offers:

* **Higher signal**: every reported finding is independently reproduced and verified, so the results focus on real bugs rather than style suggestions
* **Broader coverage**: a larger fleet of reviewer agents explores the change in parallel, which surfaces issues that a local review can miss
* **No local resource use**: the review runs entirely in a cloud sandbox, so your terminal stays free for other work while it runs

## Requirements

Ultrareview requires authentication with a claude.ai account because it runs as a cloud session on Anthropic's infrastructure. To switch from an API key, unset `ANTHROPIC_API_KEY` or any other [credential that takes priority over a `/login` sign-in](/docs/en/authentication#authentication-precedence), restart Claude Code, then run `/login` with your claude.ai account.

Your plan, provider, and organization also affect whether you can run ultrareview:

* **Team and Enterprise plans**: you need Claude Code v2.1.321 or later, access to [cloud sessions](/docs/en/claude-code-on-the-web), and [usage credits turned on](#pricing-and-free-runs) for your organization. On an earlier version, `/code-review ultra` runs a local review in your session instead.
* **Amazon Bedrock, Google Cloud's Agent Platform, and Microsoft Foundry**: ultrareview isn't available, and `/code-review ultra` runs a local review in your session instead
* **Compliance settings**: you can't run ultrareview if your organization has enabled Zero Data Retention, has the [HIPAA configuration](/docs/en/hipaa-setup) applied to Claude Code and Cowork, or uses [customer-managed encryption keys](https://platform.claude.com/docs/en/manage-claude/cmek) (CMEK)
* **Self-hosted environments**: Claude Code refuses to start ultrareview while your organization has the [**Allow self-hosted environments** setting](/docs/en/self-hosted-environments#availability-and-limitations) turned on

You also need [feature-flag fetching](/docs/en/env-vars#features-that-need-feature-flag-fetching). Claude Code skips that fetch when you set an environment variable such as `CLAUDE_CODE_DISABLE_NONESSENTIAL_TRAFFIC`.

If you can't run ultrareview, run `/code-review` to review your changes locally.

## Run ultrareview from the CLI

To review the diff between your current branch and the default branch, including uncommitted and staged changes, run this command in any git repository:

```text theme={null}
/code-review ultra
```

For a branch review, Claude Code bundles the repository state and uploads it to a cloud sandbox under the rules for [uploading a local repository to a cloud session](/docs/en/claude-code-on-the-web#send-local-repositories-without-github), which cover the size limits, the checkout requirements, and what happens to uncommitted changes in files named like credentials or keys, such as `.env` and `*.tfvars` files. When you [review a pull request](#review-a-pull-request), Claude Code uploads nothing from your machine.

In an interactive terminal session, Claude Code shows a confirmation dialog before launching, with the review scope and your remaining free runs or the estimated cost. For a branch review, the scope includes the file and line count. After you confirm, the review continues in the background while you keep using your session.

### Review against a different base

To compare against a base other than the default branch, pass the branch name. This example reviews your current branch against `develop` instead:

```text theme={null}
/code-review ultra develop
```

The base branch doesn't need to exist in your local clone; Claude Code fetches it from `origin`. If the name has a typo, Claude Code suggests the closest branch name in the error.

A commit id or tag also works as the base, and the review then covers the changes on your branch since that commit.

### Review a pull request

To review a pull request on `github.com` instead of a local branch, pass the PR number:

```text theme={null}
/code-review ultra 1234
```

The command also accepts `#1234`, `PR 1234`, and pasted PR URLs; a pasted URL must point to the repository in your current directory.

PR mode needs a repository on `github.com`. For a repository on a [GitHub Enterprise Server](/docs/en/github-enterprise-server) instance, run `/code-review ultra` without a PR number to review your local branch instead.

In PR mode, the cloud sandbox clones the pull request from `github.com` instead of uploading your working tree. It uses the GitHub account connected to your Claude account, so that account needs read access to the repository.

Run [`/web-setup`](/docs/en/web-quickstart#connect-from-your-terminal) to connect your GitHub CLI login to your Claude account.

### Post findings to the pull request

On Claude Code v2.1.227 or later, when you review a pull request on `github.com`, you can have Claude post the finished findings to the PR as a single plain comment from your own GitHub account. The comment isn't a review or an approval, and it ends with a "Generated by Claude Code" note. When you review a branch, Claude Code shows the findings in your session only.

Claude Code never posts unless you choose to on that run, and `--no-post` is the default. Posting is a choice you make for each run:

* **Interactive**: in the launch dialog, select **Run and post the findings to the PR as me**. If you add `--post` to the command, as in `/code-review ultra 1234 --post`, Claude Code preselects that choice and still asks before launching.
* **Non-interactive**: run the [`claude ultrareview` subcommand](#run-ultrareview-non-interactively) with `--post`. You consent to the post by running the subcommand with the flag, so Claude Code posts without asking. In a `claude -p '/code-review ultra'` run, Claude Code exits before the findings arrive, so it posts nothing; use the subcommand instead.

Claude Code doesn't post from your machine. It sends the review's session ID to the Anthropic API, which posts the review's stored findings as the comment through the GitHub account you've connected to Claude. Posting requires the same claude.ai sign-in as the review itself, and it isn't available on third-party providers or when you set [`CLAUDE_CODE_DISABLE_NONESSENTIAL_TRAFFIC`](/docs/en/env-vars).

In an interactive session, Claude Code starts the post when the findings arrive, so keep the session open until the review finishes. Claude Code keeps the posting choice only in that session. If the session ends before the review finishes, Claude Code posts nothing, even if you resume the conversation later.

When the post finishes, Claude tells you the outcome:

* **Posted**: Claude gives you a link to the comment.
* **Already posted**: an earlier post of the same review already put the comment on the PR, so Claude links you to the pull request instead of posting again.
* **Failed**: Claude tells you why, and the findings stay in your terminal so you can post them by hand.

### Pass a request in plain words

You can also describe what you're working on in plain words:

```text theme={null}
/code-review ultra check my auth changes
```

The review still covers your current branch, the same scope as running with no argument. Claude keeps your text as a note, shown in the launch dialog, and relates the findings to it when they arrive.

Claude Code treats your text as a note only when it has more than one word and isn't a branch name or PR reference. It reads a single word as a branch name or PR reference, so a mistyped branch name gets the closest-branch error from [Review against a different base](#review-against-a-different-base) instead of launching with a note. If your text combines a PR reference with other words, such as `check PR 123 again`, Claude Code doesn't launch either; it asks you to rerun with the PR number alone to review that PR, or without the reference to review your current branch.

> [!TIP]
>
> If your repository is too large to bundle, Claude Code prompts you to use PR mode instead. For a repository on `github.com`, push your branch and open a draft PR, then run `/code-review ultra <PR-number>`.

### Diff limits and fallbacks

Ultrareview checks the diff before any review work runs and tells you when it can't review it as-is:

* **Diff too large**: a branch review can include up to 500 changed files and 8,000 changed lines by default. The exact values can change, and the [refusal](/docs/en/errors#diff-is-too-large-for-ultrareview) names the ones in effect, the size of your diff, and the files with the most changed lines. Claude Code refuses a too-large pull request the same way, naming its file and line counts but not the per-file breakdown
* **Nothing to review**: when the diff against the base is empty, ultrareview refuses and names the branch or commit it compared against and the case you're in, such as being on the base branch itself with nothing uncommitted, or a branch whose commits are all part of the base already. It also suggests the way out for that case, such as switching to the branch with your work, staging or committing local edits, or passing a different base
* **First commit**: a repository's first commit has nothing earlier to compare with, so ultrareview reviews every file in it after you confirm in the launch dialog. If you have untracked files, it refuses instead and tells you to `git add` the ones you want reviewed. The same size limits apply.

  A first commit is reviewed whole only after that confirmation, so the `claude ultrareview` subcommand and `claude -p` refuse it and point you to an interactive session instead. Requires Claude Code v2.1.277 or later
* **No merge base**: when your branch shares no history with the base branch, or the repository has no base branch to compare with, ultrareview reviews every tracked file in the repository instead. The fallback requires a full clone and applies the same size limits. It launches only when you confirm in the launch dialog or run the `claude ultrareview` subcommand yourself. In `claude -p` and anywhere else neither happens, ultrareview refuses, says the review would cover every file, and points you to an interactive session.

  On a checkout with no branches or other refs, such as a detached HEAD created by checking out `FETCH_HEAD` after fetching a URL, Claude Code [refuses the review](/docs/en/errors#your-checkout-has-no-branches) and suggests creating a branch first

## Pricing and free runs

Ultrareview is a premium feature that bills against usage credits rather than your plan's included usage.

| Plan | Included free runs | After free runs |
| - | - | - |
| Pro | 3 free runs | billed as [usage credits](https://support.claude.com/en/articles/12429409-extra-usage-for-paid-claude-plans) |
| Max | 3 free runs | billed as [usage credits](https://support.claude.com/en/articles/12429409-extra-usage-for-paid-claude-plans) |
| Ultra | 3 free runs | billed as [usage credits](https://support.claude.com/en/articles/12429409-extra-usage-for-paid-claude-plans) |
| Team and Enterprise | none | billed to your organization |

* **Free runs**: the three Pro, Max, and Ultra runs are a one-time allotment per account and don't refresh.
* **Cost per review**: after any free runs, typically \$5 to \$25 depending on the size of the change, matching the estimate the launch dialog shows.
* **When a run counts**: once the cloud session starts. A review you stop early or that fails to complete still uses a free run; a paid review bills only for the portion that ran.

Because ultrareview always bills as usage credits outside the free runs, your account or organization must have usage credits turned on before you can launch a paid review. If usage credits aren't turned on, Claude Code blocks the launch. If you can manage billing for your account, Claude Code links you to the billing settings where you can turn on usage credits.

You can also run `/usage-credits` to check or change your usage-credits setting.

Claude Code asks you to confirm usage-credits billing once per conversation: when you start a new conversation, for example with `/clear`, Claude Code shows the confirmation again for the next paid review.

## Track a running review

A review typically takes 5 to 15 minutes. The review runs as a background task, so you can keep working in your session or start other commands. If you chose to [post the findings to the pull request](#post-findings-to-the-pull-request), keep the session open until the review finishes; if the session ends first, Claude Code posts nothing.

Use `/tasks` to see running and completed reviews, open the detail view for a review, or stop a review that is in progress. If you stop a review, Claude Code archives the cloud session and doesn't return partial findings.

Claude can also tell you that a review was stopped or that its session wasn't found:

* If the review's cloud session is stopped or [archived](/docs/en/claude-code-on-the-web#archive-sessions) on claude.ai before the review finishes, Claude tells you it was stopped.
* If the review's cloud session was deleted, or you've signed in to a different Claude account or organization since launching it, Claude tells you the session wasn't found.
* If you switched accounts, the review may still finish under the account that started it. If the review is still running, sign back in as that account and resume the conversation with `claude --resume` to re-attach it.

When the review finishes, Claude Code shows the verified findings as a notification in your session. Each finding includes the file location and an explanation of the issue so you can ask Claude to fix it directly.

## Run ultrareview non-interactively

Use the `claude ultrareview` subcommand to start an ultrareview from CI or a script without an interactive session. The subcommand launches the same review as `/code-review ultra`, blocks until the remote review finishes, and prints the findings to stdout. If the run exits with `Error: Workspace not trusted`, see [Trust the folder before the review runs](#trust-the-folder-before-the-review-runs).

```bash theme={null}
claude ultrareview
claude ultrareview 1234
claude ultrareview origin/main
```

Without arguments, the subcommand reviews the diff between your current branch and the default branch, with the same [whole-repository fallback](#diff-limits-and-fallbacks) as `/code-review ultra` when no merge base exists. Pass a PR number to [review a pull request on `github.com`](#review-a-pull-request), or a base branch to review against it; [base-branch handling](#review-against-a-different-base) matches the interactive command.

You consent to the whole-repository fallback and to the billing and terms prompt when you run the subcommand, so the run doesn't stop to confirm them. Running it yourself is what counts as consent. When Claude runs the subcommand for you instead, for example through the Bash tool, Claude Code refuses the whole-repository review.

> [!NOTE]
>
> Where [ultrareview is available](#requirements), `claude -p '/code-review ultra'` doesn't get you the findings, so use `claude ultrareview` in scripts. With `claude -p`, Claude Code launches the cloud review and exits without waiting for it. When the review would bill usage credits, the `-p` run can stop without launching it.

| Flag | Description |
| - | - |
| `--json` | Print the raw `bugs.json` payload instead of the formatted findings |
| `--timeout <minutes>` | Maximum minutes to wait for the review to finish. Defaults to 45 |
| `--post` | [Post the finished findings](#post-findings-to-the-pull-request) to the pull request as one plain comment from your GitHub account. Works on `github.com` pull request targets; on other targets, Claude Code ignores the flag and says so. Requires Claude Code v2.1.227 or later |
| `--no-post` | Don't post the findings. This is the default, and if you pass both flags, Claude Code doesn't post. Requires Claude Code v2.1.227 or later |
| `--trust-workspace` | [Trust the current folder](#trust-the-folder-before-the-review-runs) for this run only, without asking, so a script or CI job can review a checkout you haven't trusted. Takes no value: put a PR number or base branch before it. Requires Claude Code v2.1.309 or later |

`claude ultrareview` writes its progress messages to stderr so stdout stays parseable.

Running `claude ultrareview` requires the same authentication and usage-credits configuration as `/code-review ultra`.

The subcommand exits with one of three codes:

* **0**: the review completed, with or without findings
* **1**: the review failed to launch or was stopped before it finished, the cloud session errored, or the timeout elapsed. The code is also 1 when the [folder isn't trusted](#trust-the-folder-before-the-review-runs), including when you answer `n`, press Enter, or press Ctrl-C at the trust question.
* **130**: you pressed Ctrl-C while the subcommand was launching the review, waiting for the findings, or sending the `--post` comment, rather than at the trust question

If the subcommand exits before the findings arrive, they never reach your terminal. The review may still be running in the cloud. Running the subcommand again starts a new review rather than resuming that one, and the new review [uses a free run or bills as usage credits](#pricing-and-free-runs).

With `--post`, the subcommand starts the post right after printing the findings, and prints the link to stderr.

* If the run fails, is stopped, or times out, the subcommand posts nothing.
* If the review completes but the comment isn't posted, Claude Code prints the reason to stderr, and the findings stay on stdout so you can post them by hand.

For automatic reviews on GitHub pull requests, [Code Review](/docs/en/code-review) integrates with your repository directly and posts findings as inline PR comments without a CLI step.

### Trust the folder before the review runs

When `claude ultrareview` asks `Trust <folder>? [y/N]`, answer `y` to [trust the folder](/docs/en/permissions#project-allow-rules-and-workspace-trust). Trust it only if you trust its code, because git and Claude Code can then run programs named in its git configuration and project settings.

When it can't ask you, such as in a CI job or with output sent to a file, it exits with [`Error: Workspace not trusted`](/docs/en/errors#workspace-not-trusted-when-running-claude-ultrareview). Append `--trust-workspace` to trust the folder for that run:

```bash theme={null}
claude ultrareview 1234 --trust-workspace
```

To review an untrusted pull request, run `claude ultrareview <PR number> --trust-workspace` from a branch you trust. The PR is [cloned in the cloud](#review-a-pull-request), so you don't need its branch locally.

## How ultrareview compares to /code-review

Both reviews examine code, but you use them at different stages of your workflow.

| | `/code-review` | `/code-review ultra` |
| - | - | - |
| Target | your working diff, a pull request, a branch, or a path | your working diff or a pull request |
| Runs | locally in your session | in a cloud sandbox |
| Depth | scales with the effort argument | multi-agent fleet with independent verification |
| Duration | seconds to a few minutes | roughly 5 to 15 minutes |
| Cost | counts toward normal usage | roughly \$5 to \$25 per review after any free runs |
| Best for | quick feedback while iterating | pre-merge confidence on substantial changes |

Use `/code-review` for fast feedback as you work, or pass a PR number to review a teammate's pull request before approving it. Use `/code-review ultra` before merging a substantial change when you want a deeper pass that catches issues a local review might miss.

## Related resources

* [Use Claude Code in the cloud](/docs/en/claude-code-on-the-web): learn how cloud sessions and cloud sandboxes work
* [Manage costs effectively](/docs/en/costs): track usage and set spending limits