# Use Claude Code in VS Code
Source: https://code.claude.com/docs/en/vs-code

Install the Claude Code extension for VS Code or Cursor, sign in, and have your first conversation with Claude in a chat panel beside your files.

The Claude Code extension adds a chat panel to VS Code, next to the files you're working on. Claude can read, create, and edit files in your project and run commands, whether you're writing code, documentation, or notes. You can review its plans and edits in the editor.

The extension is the recommended way to use Claude Code in VS Code, and you can also install it in Cursor and other editors built on VS Code.

The other VS Code extension pages cover these topics:

* [Use the VS Code extension](/docs/en/vs-code-guide)
  * [Parts of the VS Code extension](/docs/en/vs-code-guide#other-ways-to-open-claude-code)
  * [Chat with Claude](/docs/en/vs-code-guide#use-the-chat-panel)
  * [Attach files, switch models, and run commands](/docs/en/vs-code-guide#use-the-prompt-box)
  * [Add context to a prompt](/docs/en/vs-code-guide#add-context-to-a-prompt)
  * [Keep your selection and open file out of your messages](/docs/en/vs-code-guide#keep-your-selection-and-open-file-out-of-your-messages)
  * [Let Claude read your terminal commands and open tabs](/docs/en/vs-code-guide#let-claude-read-your-terminal-commands-and-open-tabs)
  * [Have Claude ask first, or turn off terminal and tab access](/docs/en/vs-code-guide#control-access-to-your-terminal-and-tabs)
  * [Queue a message while Claude works](/docs/en/vs-code-guide#queue-a-message-while-claude-works)
  * [Change the model and effort level](/docs/en/vs-code-guide#change-the-model-and-effort-level)
  * [Work with Claude's responses](/docs/en/vs-code-guide#work-with-responses)
  * [View diagrams in responses](/docs/en/vs-code-guide#mermaid-diagrams-in-responses)
  * [Check context usage and the prompt cache](/docs/en/vs-code-guide#prompt-box-indicators)
  * [Control and review edits](/docs/en/vs-code-guide#review-and-undo-edits)
  * [Switch permission modes](/docs/en/vs-code-guide#switch-permission-modes)
  * [Review a plan before Claude starts](/docs/en/vs-code-guide#review-a-plan)
  * [Review a proposed edit](/docs/en/vs-code-guide#review-a-proposed-edit)
  * [Review changes after Claude edits](/docs/en/vs-code-guide#review-a-sessions-changes)
  * [Rewind with checkpoints](/docs/en/vs-code-guide#rewind-with-checkpoints)
  * [Commit changes and open a pull request](/docs/en/vs-code-guide#commit-changes-and-open-a-pull-request)
  * [Edit Jupyter notebooks](/docs/en/vs-code-guide#work-with-jupyter-notebooks)
  * [Manage sessions and background tasks](/docs/en/vs-code-guide#manage-sessions)
  * [Resume past conversations](/docs/en/vs-code-guide#resume-past-conversations)
  * [Find a missing session](/docs/en/vs-code-guide#find-a-missing-session)
  * [Resume cloud sessions from claude.ai](/docs/en/vs-code-guide#resume-cloud-sessions-from-claude-ai)
  * [Run multiple conversations](/docs/en/vs-code-guide#run-multiple-conversations)
  * [Check on subagents and background tasks](/docs/en/vs-code-guide#monitor-background-processes)
  * [Move a running command or subagent to the background](/docs/en/vs-code-guide#move-a-running-command-or-subagent-to-the-background)
  * [Rename, archive, or delete a session](/docs/en/vs-code-guide#archive-or-restore-a-session)
  * [Organize sessions into groups](/docs/en/vs-code-guide#organize-sessions-into-groups)
  * [Filter the sessions list](/docs/en/vs-code-guide#filter-the-sessions-list)
  * [Continue conversations after a reload](/docs/en/vs-code-guide#continue-conversations-after-a-reload)
  * [Connect MCP servers, plugins, and Chrome](/docs/en/vs-code-guide#connect-mcp-servers-plugins-and-chrome)
  * [Connect to external tools with MCP](/docs/en/vs-code-guide#connect-to-external-tools-with-mcp)
  * [Manage plugins](/docs/en/vs-code-guide#manage-plugins)
  * [Automate browser tasks with Chrome](/docs/en/vs-code-guide#automate-browser-tasks-with-chrome)
* [VS Code extension settings and shortcuts](/docs/en/vs-code-settings)
  * [Change common settings](/docs/en/vs-code-settings#change-common-settings)
  * [Turn the New Look setting on or off](/docs/en/vs-code-settings#turn-the-new-look-on-or-off)
  * [Controls that depend on the New Look setting](/docs/en/vs-code-settings#differences-with-new-look-off)
  * [Choose where the chat panel opens](/docs/en/vs-code-settings#choose-where-claude-lives)
  * [Change the chat panel's font](/docs/en/vs-code-settings#change-the-font)
  * [Keep selections in excluded or gitignored files out of your messages](/docs/en/vs-code-settings#selected-text-from-excluded-or-ignored-files)
  * [Use or turn off suggested prompts](/docs/en/vs-code-settings#use-or-turn-off-suggested-prompts)
  * [VS Code extension settings](/docs/en/vs-code-settings#extension-settings)
  * [Permission and context settings](/docs/en/vs-code-settings#permission-and-context-settings)
  * [Appearance settings](/docs/en/vs-code-settings#appearance-settings)
  * [Keyboard and session settings](/docs/en/vs-code-settings#keyboard-and-session-settings)
  * [Startup settings](/docs/en/vs-code-settings#startup-settings)
  * [Use the prompt box's command menu](/docs/en/vs-code-settings#command-menu)
  * [VS Code commands and shortcuts](/docs/en/vs-code-settings#vs-code-commands-and-shortcuts)
  * [Commands to open and navigate Claude Code](/docs/en/vs-code-settings#commands-to-open-and-navigate-claude-code)
  * [Commands for prompts and edits](/docs/en/vs-code-settings#commands-for-prompts-and-edits)
  * [Commands for sessions, logs, and sign-out](/docs/en/vs-code-settings#commands-for-sessions-logs-and-sign-out)
  * [Use a screen reader](/docs/en/vs-code-settings#use-a-screen-reader)
  * [Move through a conversation with a screen reader](/docs/en/vs-code-settings#move-through-a-conversation-with-a-screen-reader)
  * [Use the keyboard to change where an approval is saved](/docs/en/vs-code-settings#change-where-a-permission-approval-is-saved)
  * [Connect the Claude Code CLI, scripts, and links to VS Code](/docs/en/vs-code-settings#use-the-cli-and-launch-links)
  * [VS Code extension vs. Claude Code CLI](/docs/en/vs-code-settings#vs-code-extension-vs-claude-code-cli)
  * [Run the Claude Code CLI with VS Code](/docs/en/vs-code-settings#run-cli-in-vs-code)
  * [Continue a chat panel conversation in the CLI](/docs/en/vs-code-settings#continue-a-conversation-in-the-cli)
  * [Switch to terminal mode](/docs/en/vs-code-settings#switch-to-terminal-mode)
  * [How the Claude Code CLI connects to VS Code](/docs/en/vs-code-settings#the-built-in-ide-mcp-server)
  * [Editor context the CLI sends](/docs/en/vs-code-settings#editor-context-the-cli-sends)
  * [Connection security for the IDE MCP server](/docs/en/vs-code-settings#ide-server-connection-security)
  * [Tools on the IDE MCP server](/docs/en/vs-code-settings#ide-server-tools)
  * [Match the VS Code diagnostics tools in hooks and permission rules](/docs/en/vs-code-settings#cover-diagnostics-in-hooks-and-permission-rules)
  * [Confirm Jupyter notebook cell runs](/docs/en/vs-code-settings#confirm-notebook-cell-runs)
  * [Open a Claude Code tab from other tools](/docs/en/vs-code-settings#launch-a-vs-code-tab-from-other-tools)
  * [Share a plugin install link](/docs/en/vs-code-settings#share-a-plugin-install-link)
  * [Disable or uninstall the VS Code extension](/docs/en/vs-code-settings#uninstall-the-extension)
* [Troubleshoot the VS Code extension](/docs/en/vs-code-troubleshooting)
  * [Look up an error message](/docs/en/vs-code-troubleshooting#fix-common-issues)
  * [A button or command is missing](/docs/en/vs-code-troubleshooting#a-button-or-command-is-missing)
  * [Fix install, startup, and sign-in problems](/docs/en/vs-code-troubleshooting#fix-startup-and-sign-in-problems)
  * [You can't install the VS Code extension](/docs/en/vs-code-troubleshooting#extension-wont-install)
  * [Claude icon not visible](/docs/en/vs-code-troubleshooting#spark-icon-not-visible)
  * [The chat panel is blank or couldn't load](/docs/en/vs-code-troubleshooting#the-chat-panel-is-blank-or-couldn%E2%80%99t-load)
  * [The chat panel asks you to sign in](/docs/en/vs-code-troubleshooting#the-panel-asks-you-to-sign-in)
  * [Claude doesn't respond](/docs/en/vs-code-troubleshooting#claude-code-never-responds)
  * [Fix session problems](/docs/en/vs-code-troubleshooting#fix-session-problems)
  * [A conversation is still open somewhere else](/docs/en/vs-code-troubleshooting#the-conversation-is-still-open-somewhere-else)
  * [A resumed conversation is blank at first](/docs/en/vs-code-troubleshooting#a-resumed-conversation-is-blank-at-first)
  * [A conversation freezes or was not reopened](/docs/en/vs-code-troubleshooting#a-conversation-was-not-reopened)
  * [Plan mode is off after you resume](/docs/en/vs-code-troubleshooting#plan-mode-is-off-after-you-resume)
  * [Run in background is missing under a subagent](/docs/en/vs-code-troubleshooting#the-run-in-background-action-is-missing-under-a-subagent)
  * [Claude can't see your terminal commands or open tabs](/docs/en/vs-code-troubleshooting#troubleshoot-access-to-your-terminal-and-tabs)
  * [Fix keyboard shortcuts](/docs/en/vs-code-troubleshooting#fix-keyboard-shortcuts)
  * [Cmd+Esc does nothing on macOS](/docs/en/vs-code-troubleshooting#cmd-esc-does-nothing-on-macos)
  * [Ctrl+J adds a new line in the prompt box](/docs/en/vs-code-troubleshooting#ctrl-j-adds-a-new-line-in-the-prompt-box)
  * [Dictation or the Cloud tab fails behind a TLS-inspecting proxy](/docs/en/vs-code-troubleshooting#dictation-or-the-web-tab-fails-behind-a-tls-inspecting-proxy)
  * [Math in a response shows as code instead of an equation](/docs/en/vs-code-troubleshooting#a-formula-shows-as-raw-latex)
  * [VS Code extension returns after an uninstall](/docs/en/vs-code-troubleshooting#an-uninstalled-extension-comes-back)
  * [Remove data after you uninstall the VS Code extension](/docs/en/vs-code-troubleshooting#remove-leftover-data)
  * [Report a problem](/docs/en/vs-code-troubleshooting#report-a-problem)
  * [Feedback is turned off](/docs/en/vs-code-troubleshooting#feedback-is-turned-off)

## Install the VS Code extension

To install the Claude Code extension for VS Code, select your editor, then click **Install** on the page that opens:

> [card] [Install for VS Code](vscode:extension/anthropic.claude-code)

> [card] [Install for Cursor](cursor:extension/anthropic.claude-code)

You can also search for "Claude Code" in your editor's Extensions view, or get it from [Open VSX](https://open-vsx.org/extension/Anthropic/claude-code) for other editors built on VS Code.

> [!NOTE]
>
> Extension marketplaces are third-party software, which Anthropic doesn't endorse, maintain, or audit. Anthropic submits extensions for publication to the Visual Studio Marketplace and Open VSX Registry.

After you install the extension, [open Claude Code and sign in](#get-started).

### Prerequisites

To use the VS Code extension, you need the following:

* VS Code 1.94.0 or later
* A [Claude plan](https://claude.com/pricing) that includes Claude Code, or a [Claude Console](https://platform.claude.com/) account if you pay for API usage

If your organization provides Claude through Amazon Bedrock, Google Cloud, Microsoft Foundry, or its own gateway, see [Sign in and check usage](#sign-in-and-check-usage).

## Start your first conversation

The VS Code extension includes its own copy of Claude Code for the chat panel, so all that's left is to sign in.

> [!TIP]
>
> For a guided tour inside VS Code, open the Command Palette with `Cmd+Shift+P` (Mac) or `Ctrl+Shift+P` (Windows/Linux) and run **Claude Code: Open Walkthrough**.

With a project open in VS Code, follow these steps to ask Claude a question and have it make an edit:

**1. Open the chat panel**

Open any file, then click the Claude icon, an orange starburst, at the top right of the editor. If it's missing, see [Claude icon not visible](/docs/en/vs-code-troubleshooting#spark-icon-not-visible).

![Top of the VS Code editor with a file open and the Claude icon outlined at the top right](https://mintcdn.com/claude-code/ixJJjRL6jU0loJl0/images/vs-code-editor-icon.png?fit=max\&auto=format\&n=ixJJjRL6jU0loJl0\&q=85\&s=d06871283abe8fab813f7a5774b25be6)

**2. Sign in**

If the chat panel shows a sign-in screen, click **Claude.ai subscription** for a Claude plan, or [**Anthropic Console**](#sign-in-with-an-anthropic-account) if you pay for API usage. Finish signing in from your browser.

**3. Ask a question**

Type a question in the [prompt box](/docs/en/vs-code-guide#use-the-prompt-box) at the bottom of the chat panel and press `Enter`. By default, Claude sees which file you have open and the text you select, and it can search and read the rest of your project to answer.

**4. Ask for an edit**

Ask Claude to fix any typos in the open file. By default on v2.1.283 or later, conversations start in [auto mode](/docs/en/permission-modes#which-mode-a-session-starts-in), so Claude makes the edit without asking. To approve each edit first, [switch to Manual mode](/docs/en/vs-code-guide#switch-permission-modes).

This screenshot shows a conversation in the chat panel, beside an open file:

![VS Code editor with the chat panel open on the right side, showing a conversation with Claude](https://mintcdn.com/claude-code/hNjiHY9k1nEaBylM/images/vs-code-extension-interface.jpg?fit=max\&auto=format\&n=hNjiHY9k1nEaBylM\&q=85\&s=e9b6a7518c4c29f0bb86a233cc358ca8)

> [!NOTE]
>
> The screenshots show the default design for first-time installs in desktop VS Code as of v2.1.339. If your chat panel looks different, turn on the [**New Look** setting](/docs/en/vs-code-settings#turn-the-new-look-on-or-off).

## VS Code extension features

After your first conversation, these are the main things you can do with the VS Code extension:

* **[Chat with Claude](/docs/en/vs-code-guide#use-the-chat-panel)**: point Claude at files, switch models, and work with its responses.
* **[Control and review edits](/docs/en/vs-code-guide#review-and-undo-edits)**: approve each edit, review a plan first, or undo changes.
* **[Manage sessions and background tasks](/docs/en/vs-code-guide#manage-sessions)**: run conversations side by side and resume past ones.
* **[Connect other tools](/docs/en/vs-code-guide#connect-mcp-servers-plugins-and-chrome)**: add [MCP servers](/docs/en/mcp) and [plugins](/docs/en/plugins/overview), or let Claude use Chrome.
* **[Sign in and check usage](#sign-in-and-check-usage)**: switch accounts, use a provider, and see your usage.

## Sign in and check usage

You can use the VS Code extension with a claude.ai subscription, a Claude Console account, a [third-party provider](#use-third-party-providers), or your organization's [Claude apps gateway](#sign-in-to-a-claude-apps-gateway).

### Sign in with an Anthropic account

To sign in, click the button for your account on the chat panel's sign-in screen, then finish in your browser:

* **Claude.ai subscription**: use a Pro, Max, Ultra, Team, or Enterprise plan
* **Anthropic Console**: use a Claude Console account and pay for API usage. When you sign in, Claude Code creates an API key in your Console organization.
* **Anthropic Console (no API key)**: if you see this button, you can pay for API usage [without creating an API key](/docs/en/authentication#sign-in-without-an-api-key)

If your browser doesn't open during sign-in, sign in at the URL shown in the chat panel. Back in VS Code, paste the authorization code you receive and click **Continue**.

### Switch accounts or sign out

The VS Code extension and the [Claude Code CLI](/docs/en/vs-code-settings#vs-code-extension-vs-claude-code-cli) share one [saved login](/docs/en/authentication#credential-management). To see or change which account you're using, type `/` in the [prompt box](/docs/en/vs-code-guide#use-the-prompt-box) and select one of these entries:

* **Status**: check which account you're signed in to
* **Switch account**: open the sign-in screen and sign in with another account
* **Sign out**: sign out of your Anthropic account. You also [lose saved MCP server logins and plugin secrets](/docs/en/troubleshoot-install#not-logged-in-or-token-expired).

If you use a [third-party provider](#use-third-party-providers), you won't see the **Sign out** entry. In most cases, you won't see the **Switch account** entry either.

### Use third-party providers

By default, Claude Code connects directly to Anthropic's API. If you use Claude through Amazon Bedrock, Google Cloud's Agent Platform, or Microsoft Foundry, follow these steps to connect the VS Code extension to that provider:

**1. Turn off the sign-in screen**

Open the [**Disable Login Prompt** setting](vscode://settings/claudeCode.disableLoginPrompt), or search VS Code's settings for `claudeCode.disableLoginPrompt`, and check the box.

**2. Set up your provider**

Follow the guide for [Amazon Bedrock](/docs/en/amazon-bedrock), [Google Cloud's Agent Platform](/docs/en/google-vertex-ai), or [Microsoft Foundry](/docs/en/microsoft-foundry).

**3. Save your provider's environment variables**

Put the environment variables from your provider's guide in the [`env`](/docs/en/settings-reference#env) block of `~/.claude/settings.json` so the extension and the [Claude Code CLI](/docs/en/vs-code-settings#vs-code-extension-vs-claude-code-cli) both get them. `CLAUDE_CODE_USE_FOUNDRY` is one example.

On a third-party provider, features that need a claude.ai account aren't available, such as [plan usage bars](#check-account-and-usage), [voice dictation](/docs/en/voice-dictation), and [resuming cloud sessions](/docs/en/vs-code-guide#resume-cloud-sessions-from-claude-ai).

### Sign in to a Claude apps gateway

If your organization runs a [Claude apps gateway](/docs/en/claude-apps-gateway), you can sign in to it from the chat panel once the [gateway URL is set](/docs/en/claude-apps-gateway#set-the-gateway-url) on your computer. Requires Claude Code v2.1.316 or later.

**1. Open the sign-in screen**

If you see a conversation in place of the sign-in screen, type `/` in the prompt box and select **Sign in to Cloud gateway**. If you don't see that entry, select **Switch account**.

**2. Select the gateway**

On the sign-in screen, click the button labeled **Cloud gateway**.

**3. Check the gateway's identity**

Compare the gateway URL and any certificate fingerprint you're shown with what your administrator published. If either differs, click **Cancel sign-in** and tell your administrator. Otherwise, click **Sign in** for the URL and **Yes, trust this gateway** for the fingerprint.

**4. Check the code in your browser**

On the page that opens in your browser, check that the code matches the one in the chat panel. If it does, continue and sign in with your work account. If it doesn't, close the page and tell your administrator.

If the sign-in screen shows a message that ends with `managed by your organization and must be completed in the terminal.`, update the VS Code extension. If the message stays, or you'd rather not update, [install the Claude Code CLI](/docs/en/setup), click **Run `claude` in terminal**, and run `/login` there.

### Check account and usage

To see your plan usage or a session's cost, type `/usage` in the [prompt box](/docs/en/vs-code-guide#use-the-prompt-box). The figures in the dialog that opens depend on how you signed in:

* **A claude.ai subscription**: you see bars for your plan limits and a [breakdown of what counts against them](/docs/en/costs#plan-usage-breakdown)
* **Sign-ins without plan limits, such as an API key or a third-party provider**: you see this session's cost and token usage

## Next steps

These pages cover everyday tasks, fixes, settings, and policies for the VS Code extension:

* [Use the VS Code extension](/docs/en/vs-code-guide): chat with Claude, review edits, manage sessions, and connect tools
* [Troubleshoot the VS Code extension](/docs/en/vs-code-troubleshooting): look up an error or fix a chat panel that doesn't open
* [Settings and shortcuts](/docs/en/vs-code-settings): move the chat panel, find a shortcut, or [use a screen reader](/docs/en/vs-code-settings#use-a-screen-reader)
* [VS Code extension vs. Claude Code CLI](/docs/en/vs-code-settings#vs-code-extension-vs-claude-code-cli): see what they share and what's CLI-only
* [Disable or uninstall the VS Code extension](/docs/en/vs-code-settings#uninstall-the-extension): turn it off or remove it
* [Security](/docs/en/security) and [data usage](/docs/en/data-usage): Claude Code's safeguards and data policies