# Use the VS Code extension
Source: https://code.claude.com/docs/en/vs-code-guide

Chat with Claude in VS Code: add files, switch models, review and undo edits, manage sessions, and connect MCP servers, plugins, and Chrome.

Once you [install the VS Code extension](/docs/en/vs-code#install-the-extension) and sign in, you can chat with Claude, review its edits, manage sessions, and connect other tools.

## Parts of the VS Code extension

The VS Code extension adds a chat panel where you talk with Claude, a list of your sessions, and icons that open them.

![VS Code window with seven numbered parts: Activity Bar Claude icon, sessions list, editor Claude icon, chat panel, Session history button, prompt box, and Status Bar entry](https://mintcdn.com/claude-code/hNjiHY9k1nEaBylM/images/vs-code-window-parts.png?fit=max\&auto=format\&n=hNjiHY9k1nEaBylM\&q=85\&s=c6a1618d76297e4cd1947d3bef552a21)

The following table describes each numbered part:

| Number | Part | Use it to |
| :- | :- | :- |
| 1 | Claude icon in the Activity Bar | Open the sessions list (2) |
| 2 | [Sessions list](#resume-past-conversations) | See past and running conversations for the folder you have open |
| 3 | Claude icon in the editor | Open the chat panel (4) while you have a file open |
| 4 | [Chat panel](#use-the-chat-panel) | Read your conversation with Claude, in an [editor tab or a sidebar](/docs/en/vs-code-settings#choose-where-claude-lives) |
| 5 | [**Session history** button](#resume-past-conversations) | Find a past conversation |
| 6 | [Prompt box](#use-the-prompt-box) | Type prompts, attach files, and pick a model |
| 7 | **Claude Code** in the Status Bar | Open the chat panel (4), with or without a file open |

You can also open the chat panel from the Command Palette: press `Cmd+Shift+P` (Mac) or `Ctrl+Shift+P` (Windows/Linux) and run **Claude Code: Open in New Tab**.

> [!NOTE]
>
> The screenshots show the default design for first-time installs in desktop VS Code as of v2.1.339. If your chat panel looks different, turn on the [**New Look** setting](/docs/en/vs-code-settings#turn-the-new-look-on-or-off).

## Chat with Claude

You talk with Claude in the [chat panel](#other-ways-to-open-claude-code), which shows your conversation above the prompt box. To open it, open a file and click the Claude icon at the top right of the editor.

### Attach files, switch models, and run commands

The prompt box is where you write to Claude and control the conversation. Find it at the bottom of the chat panel. Press `Enter` to send a prompt and `Shift+Enter` to add a new line.

This close-up numbers the controls in the prompt box:

![Prompt box with six numbered controls: 1 plus, 2 slash, 3 model name, 4 X beside the selected line count, 5 mode name, and 6 send arrow](https://mintcdn.com/claude-code/hNjiHY9k1nEaBylM/images/vs-code-prompt-box.png?fit=max\&auto=format\&n=hNjiHY9k1nEaBylM\&q=85\&s=ab5bc3230ca5f0e0244cc57a9e435ca5)

This table describes each numbered control:

| Number | Control | Click it to |
| :- | :- | :- |
| 1 | **+** | [Attach a file](#add-context-to-a-prompt) |
| 2 | **/** | Open the [command menu](/docs/en/vs-code-settings#command-menu) to run commands, change settings, or [switch accounts](/docs/en/vs-code#switch-accounts-or-sign-out) |
| 3 | Model name | [Change the model and how much it thinks](#change-the-model-and-effort-level) |
| 4 | **X** beside the selected line count | [Exclude the selected lines](#keep-your-selection-and-open-file-out-of-your-messages) from your message |
| 5 | Mode name, such as **Auto** | [Choose when Claude asks for permission](#switch-permission-modes) |
| 6 | Arrow | Send your prompt |

While Claude works and the prompt box is empty, the arrow becomes a **Stop** button that stops the response. Work that Claude started [in the background](#monitor-background-processes) can keep running after you click **Stop**.

### Add context to a prompt

By default, Claude sees which file you have open and the text you select. You can add files, lines, terminal output, or attachments in these ways:

* **A file or folder**: type `@` and part of its name in the prompt box, then select a match. For example, `@auth` matches `auth.js` and `AuthService.ts`. You can also right-click a file or folder in VS Code's Explorer and select **Claude Code: Add to Chat**.
* **Specific lines**: select them in the editor and press `Option+K` (Mac) or `Alt+K` (Windows/Linux) to insert a reference such as `@app.ts#5-10`
* **Terminal output**: type `@terminal:` and the terminal's title in the prompt box, with underscores in place of spaces
* **An attachment**: paste an image into the prompt box, or click its **+** button and select **Attach file**

This screenshot shows a question about two selected lines in a Python file:

![VS Code editor with lines 2-3 selected in a Python file, and the chat panel showing a question about those lines with an @-mention reference](https://mintcdn.com/claude-code/hNjiHY9k1nEaBylM/images/vs-code-send-prompt.png?fit=max\&auto=format\&n=hNjiHY9k1nEaBylM\&q=85\&s=307b457c2cd9e1a75826386b37f41070)

#### Keep your selection and open file out of your messages

To drop one selection from your message, click the **X** beside the [selected line count](#use-the-prompt-box) in the prompt box. The count returns when you select different text.

To stop sending your selection or the open file's path automatically, turn off the matching VS Code setting:

* **Selected text**: turn off the [Attach Selection setting](vscode://settings/claudeCode.attachSelection). Requires Claude Code v2.1.300 or later.
* **Open file**: turn off the [Attach Open File setting](vscode://settings/claudeCode.attachOpenFile). The file stays out unless your message includes text you selected in it.

Both settings also apply when you run the [Claude Code CLI](/docs/en/vs-code-settings#run-cli-in-vs-code) in VS Code's integrated terminal. Only the chat panel [withholds text you select in some excluded or ignored files](/docs/en/vs-code-settings#selected-text-from-excluded-or-ignored-files).

### Let Claude read your terminal commands and open tabs

In the chat panel, Claude can look up what you ran in VS Code's integrated terminal and which files you have open. For example, you can ask "why did my build fail?" without pasting the output. Requires extension version 2.1.339 or later. If this doesn't work, see [Claude can't see your terminal commands or open tabs](/docs/en/vs-code-troubleshooting#troubleshoot-access-to-your-terminal-and-tabs).

Unless you [add a rule](#control-access-to-your-terminal-and-tabs), your [permission mode](#switch-permission-modes) controls whether Claude asks you first:

* **Manual or Accept edits**: Claude asks by default. The **Allow reading this terminal text?** prompt shows the text Claude would receive.
* **Auto, Plan, or Bypass permissions**: Claude might not ask. If you have a [`Read` deny rule](/docs/en/permissions#read-and-edit), it asks before it reads your terminal.

> [!WARNING]
>
> Terminal output can include secrets or the contents of files you keep from Claude. The VS Code extension masks likely secrets in the output Claude looks up but can miss some. `Read` rules, [hooks](/docs/en/hooks) on the `Read` tool, and the [sandbox](/docs/en/sandboxing) don't filter terminal text. If you rely on them to hide files, [have Claude ask first](#control-access-to-your-terminal-and-tabs).

#### Have Claude ask first, or turn off terminal and tab access

To have Claude ask before it reads your terminal or lists your tabs, add an `ask` [permission rule](/docs/en/permissions#mcp) for the tool it uses. To turn a tool off, add a `deny` rule.

Use these tool names in your rules:

| Tool | What Claude receives |
| - | - |
| `mcp__claude-vscode__getTerminalCommands` | Recent commands started in a workspace folder, in terminals that are still open, with their exit codes and the end of their output |
| `mcp__claude-vscode__getOpenEditors` | The paths of the workspace files in your editor tabs, the line numbers in view, and which files have unsaved changes |

To add a rule, type `/` in the [prompt box](#use-the-prompt-box) and select **Permissions**, or edit `~/.claude/settings.json`.

The VS Code extension picks up rules from the same places as the Claude Code CLI: your user, project, and local [settings files](/docs/en/settings#settings-files-and-who-they-affect) and your organization's [managed settings](/docs/en/managed-settings).

With the following rules in `~/.claude/settings.json`, Claude asks before it reads your terminal and can't list your tabs:

```json theme={null}
{
  "permissions": {
    "ask": ["mcp__claude-vscode__getTerminalCommands"],
    "deny": ["mcp__claude-vscode__getOpenEditors"]
  }
}
```

Your active file and selection reach Claude separately from these tools. To stop that, [keep your selection and open file out of your messages](#keep-your-selection-and-open-file-out-of-your-messages).

### Queue a message while Claude works

To queue your next prompt, send it while Claude is working. The [queued message](/docs/en/interactive-mode#queue-messages-while-claude-works) keeps the selection you had when you sent it.

### Change the model and effort level

To switch models, click the current model's name at the bottom of the [prompt box](#use-the-prompt-box), or type `/model` there. The model picker that opens also has these controls when the model supports them:

* **Effort**: select an [effort level](/docs/en/model-config#adjust-effort-level). The `max` level lasts for this session, and any other level becomes your default for that model.
* **Ultracode**: turn on this switch to have Claude plan a multi-agent [workflow](/docs/en/workflows#let-claude-decide-with-ultracode) for each substantive task in this session. Requires [dynamic workflows](/docs/en/workflows).

[Extended thinking](/docs/en/model-config#extended-thinking) lets Claude spend more time reasoning through complex problems. To turn off extended thinking on models that allow it, type `/` in the prompt box and turn off the **Thinking** switch.

### Work with Claude's responses

This table shows how to save, search, read, and ask about a conversation. Type commands that start with `/` in the prompt box.

| To | Do this |
| :- | :- |
| Copy a response | Hover over it and click **Copy response**, or type `/copy` for the latest one |
| Save a response to come back to | Hover over it and click **Bookmark response**. To reread this session's bookmarks next to the conversation, type `/bookmarks` and select one |
| Copy the whole conversation as plain text or save it to a file | Type `/export` |
| Search the conversation | Click in the chat panel and press `Cmd+F` (Mac) or `Ctrl+F` (Windows/Linux). In the sidebar, search requires the [**New Look** setting](/docs/en/vs-code-settings#turn-the-new-look-on-or-off) and extension version 2.1.339 or later |
| [Ask a side question](/docs/en/interactive-mode#side-questions-with-%2Fbtw) without adding to the conversation | Type `/btw` and your question |
| Collapse tool calls, results, and thinking into expandable rows | Type `/` and select **Focus view** |

### View diagrams in responses

Claude can write flowcharts and other diagrams in [Mermaid](https://mermaid.js.org/), a text format for diagrams. To see them as drawings instead of code, turn on the [**New Look** setting](/docs/en/vs-code-settings#turn-the-new-look-on-or-off). Diagrams require version 2.1.334 or later of the VS Code extension.

### Check context usage and the prompt cache

Two indicators in the prompt box tell you how full the conversation is and when a response can cost more:

* **Context indicator**: shows how much of the [context window](/docs/en/context-window) you've used, and appears by default once that's more than half. The conversation [compacts](/docs/en/context-window#what-survives-compaction) automatically when it needs room. To compact sooner, type `/compact` in the prompt box.
* **Clock icon**: tracks [when the prompt cache expires](/docs/en/prompt-caching#check-the-prompt-cache-in-vs-code). After that, the next response can be slower and more expensive.

## Control and review edits

You can check Claude's work at three points: [approve a plan](#review-a-plan) before Claude starts, [review each edit](#review-a-proposed-edit) as Claude proposes it, or [read the changes](#review-a-sessions-changes) afterward. To undo edits, [rewind your files to an earlier message](#rewind-with-checkpoints).

### Switch permission modes

The [permission mode](/docs/en/permission-modes) controls when Claude asks for approval. To switch, click the current mode's name at the bottom of the [prompt box](#use-the-prompt-box) and select a permission mode:

* **Auto**: a second model reviews most actions instead of asking you. See [auto mode](/docs/en/permission-modes#eliminate-prompts-with-auto-mode) for what it reviews and blocks.
* **Manual**: Claude asks permission before file edits and most shell commands.
* **Plan**: Claude describes what it intends to do and waits for your approval before making changes.
* **Accept edits**: Claude edits [most files](/docs/en/permission-modes#protected-paths) in your workspace without asking.

To change the permission mode new conversations start in, see [how the VS Code extension chooses the starting permission mode](/docs/en/permission-modes#switch-permission-modes).

### Review a plan before Claude starts

To agree on an approach before Claude makes changes, [switch the permission mode](#switch-permission-modes) to **Plan** and send your task. To switch to **Plan** and send your task in one step, type `/plan` and the task in the prompt box.

This example plans a bug fix. Replace the text after `/plan` with your task:

```text wrap theme={null}
/plan fix the auth bug
```

The finished plan opens in the editor as a Markdown document. To give feedback before Claude starts, add inline comments to the plan. Then accept the plan or send your feedback from the approval prompt in the chat panel. To reopen the plan while you're in plan mode, type `/plan` in the prompt box.

### Review a proposed edit

When Claude asks permission to edit a text file, as it does in [Manual mode](#switch-permission-modes), a diff opens in the editor.

For example, this screenshot shows a proposed edit to a Python file and the permission prompt:

![VS Code showing a diff of Claude's proposed changes with a permission prompt asking whether to make the edit](https://mintcdn.com/claude-code/hNjiHY9k1nEaBylM/images/vs-code-edits.png?fit=max\&auto=format\&n=hNjiHY9k1nEaBylM\&q=85\&s=2b8d45dbd3fd991d1528d2823a150b4e)

> [!WARNING]
>
> Leave the diff open and unsaved until you click **Yes** or **No** in the chat panel. If you save the diff, you can accept the edit by accident. If you close it, you might lose your adjustments or reject the edit.

You can adjust the edit in these ways:

* **Keep some of the changes**: use the **Accept this change** and **Reject this change** buttons under a change, in diffs with up to 100 changes. With the [**New Look** setting](/docs/en/vs-code-settings#turn-the-new-look-on-or-off) on, you see the buttons on one change at first, and they move to the next as you decide.
* **Rewrite a change**: type in the diff.

To finish, click **Yes** in the chat panel to apply the edit with your adjustments, or **No** to reject it.

### Review changes after Claude edits

To see the files Claude edited in this session, run **Claude Code: Review Session Changes** from the Command Palette. A read-only diff tab opens. The tab can omit some files, such as those changed only by shell commands.

### Rewind with checkpoints

To undo Claude's file edits, go to the chat panel, hover over the message you sent before them, click its curved arrow button, and select **Rewind code to here**. See the [other rewind options](/docs/en/checkpointing#rewind-in-vs-code) and [what rewinding can't undo or can overwrite](/docs/en/checkpointing#limitations).

### Commit changes and open a pull request

When you're done reviewing, ask Claude to commit the edits or [open a pull request](/docs/en/common-workflows#create-pull-requests).

### Edit Jupyter notebooks

To have Claude work from your latest cells, save the notebook before you ask for an edit.

After Claude replaces a code cell, [rerun it to restore its output](/docs/en/tools-reference#replacing-a-cell-clears-its-saved-outputs-in-the-file).

## Manage sessions and background tasks

Each conversation with Claude is saved as a session, so you can come back to a task or work on several side by side.

### Resume past conversations

Click the **Session history** button at the top of the chat panel to access your past conversations, then click one to resume it. If you don't see the button, click the Claude icon in the [Activity Bar](#other-ways-to-open-claude-code) to open the sessions list.

For example, this screenshot shows the **Session history** button and four past sessions:

![Chat panel with the Session history button outlined at the top right and the list of past sessions outlined below it](https://mintcdn.com/claude-code/hNjiHY9k1nEaBylM/images/vs-code-session-history.png?fit=max\&auto=format\&n=hNjiHY9k1nEaBylM\&q=85\&s=81de9422111ca814a50aa14f5c3c1bec)

### Find a missing session

If a conversation isn't in [Session history or the sessions list](#resume-past-conversations), check these places:

* **Archived sessions**: turn off any [filters](#filter-the-sessions-list), then expand **Archived sessions** at the bottom of either list. By default, sessions [move there](#archive-or-restore-a-session) after 14 days without activity.
* **Another folder**: the lists show sessions for the folder you have open. Open the folder where you started the conversation.
* **The Cloud tab**: look there for [sessions you started on claude.ai](#resume-cloud-sessions-from-claude-ai).

An older conversation may be gone, because Claude Code [deletes sessions after 30 days by default](/docs/en/claude-directory#cleaned-up-automatically), including archived ones.

If you use the [`claudeProcessWrapper` setting](/docs/en/vs-code-settings#extension-settings), update the VS Code extension to 2.1.304 or later to see missing conversations.

### Resume cloud sessions from claude.ai

If you signed in with a claude.ai subscription, you can continue a [cloud session](/docs/en/claude-code-on-the-web) on your computer. When you resume a cloud session, the VS Code extension downloads a copy of the conversation history; changes don't sync back to claude.ai.

To resume a cloud session, open [Session history or the sessions list](#resume-past-conversations), click the **Cloud** tab, and select the session. Before v2.1.333, click the **Web** tab. When the folder you have open is a GitHub repository, the tab shows only that repository's sessions.

### Run multiple conversations

To work on another task in parallel, run **Claude Code: Open in New Tab** or **Claude Code: Open in New Window** from the Command Palette. To try a second approach with the same history, type `/fork` in the prompt box after Claude finishes responding.

To know when to go back to a conversation's tab, check the color of the dot on its icon:

* **Blue**: Claude is waiting for your permission
* **Orange**: Claude finished while the tab was hidden

### Check on subagents and background tasks

To see a session's [subagents](/docs/en/sub-agents) and [background tasks](/docs/en/tools-reference#background-commands), such as a dev server, type `/tasks` in the prompt box. The agent map opens and lists them. To read a subagent's or task's activity or stop it, click its row to open its card.

### Move a running command or subagent to the background

If a command or subagent keeps Claude waiting, click **Run in background** below its entry in the chat panel. Claude continues its turn and is notified when the work finishes. If you don't see the **Run in background** action, check [when it appears](/docs/en/vs-code-troubleshooting#the-run-in-background-action-is-missing-under-a-subagent).

### Rename, archive, or delete a session

You can rename, archive, restore, or delete a session from the [sessions list](#resume-past-conversations):

* **Rename**: hover over the session and click the rename icon
* **Archive**: hover over the session and click the archive icon
* **Restore**: turn off any [filters](#filter-the-sessions-list), expand **Archived sessions**, hover over the session, and click **Unarchive session**
* **Delete**: right-click a session that isn't open in a chat and select **Delete...**. You can't undo a delete. Requires the [**New Look** setting](/docs/en/vs-code-settings#turn-the-new-look-on-or-off) and Claude Code v2.1.339 or later.

Sessions are archived automatically after 14 days without activity unless they're open, unread, or in a [group](#organize-sessions-into-groups). To change the number of days or turn off automatic archiving, use the [`archiveInactiveSessions` setting](/docs/en/vs-code-settings#extension-settings). [Automatic cleanup](/docs/en/claude-directory#cleaned-up-automatically) still deletes archived sessions.

### Organize sessions into groups

To add a session to a new or existing group, or remove it from one, right-click it in the [sessions list](#resume-past-conversations) and select from the menu. The [menu's labels](/docs/en/vs-code-settings#differences-with-new-look-off) depend on the **New Look** setting. To move several sessions, `Cmd`-click (Mac) or `Ctrl`-click (Windows/Linux) each one, then right-click the selection.

To rename or delete a group, right-click its header in the sessions list. When you delete a group, its sessions return to the ungrouped list.

### Filter the sessions list

To narrow a long sessions list in the Activity Bar, use the filters at the top of the list. Requires Claude Code v2.1.271 or later. Archived sessions don't appear while a filter is on.

* **Filter by status**: click the funnel icon, then check the states you want to see, such as **Needs input**, **Working**, or **Completed**.
* **Active**: turn on this toggle to show only sessions that need your input, are working, or are unread, plus the session in the Claude tab you last focused. If you don't see the toggle, check **Active** in the **Filter by status** menu instead.

When the **Active** filter is on and you check other entries in the **Filter by status** menu, you also see every session that matches your checks.

### Continue conversations after a reload

After you reload the window or restart VS Code, your conversation can come back where you had it:

* **In an editor tab**: the conversation comes back with its tab
* **In the sidebar**: the conversation comes back if you sent a message or Claude finished responding within the last 10 minutes. To reopen it yourself, [resume it](#resume-past-conversations)

If the reload interrupted Claude within the last hour, Claude continues the interrupted step by default. Claude waits for you in some cases, such as when another Claude Code process has the session open. To have Claude wait for you after a reload, uncheck the [`continueAfterReload` setting](/docs/en/vs-code-settings#extension-settings).

> [!NOTE]
>
> [Variables](/docs/en/env-vars#variables) that start with `CLAUDE_CODE_RESUME_` have no effect in the chat panel when you set them in VS Code's environment or the [`environmentVariables` setting](/docs/en/vs-code-settings#startup-settings).

## Connect MCP servers, plugins, and Chrome

You can connect Claude to other services with [Model Context Protocol (MCP)](/docs/en/mcp) servers, add features with [plugins](/docs/en/plugins/overview), and let Claude use your Chrome browser.

### Connect to external tools with MCP

To give Claude access to external tools, databases, and APIs, add an [MCP server](/docs/en/mcp) with these steps:

1. Type `/mcp` in the [prompt box](#use-the-prompt-box).
2. In the dialog, click **Add server** and enter a name.
3. For a local command, select the stdio transport and enter the command. For a URL, select the HTTP transport and enter the URL.
4. Select a [scope](/docs/en/mcp#mcp-installation-scopes), then click **Add server** at the bottom of the form.
5. Start a new conversation, type `/mcp` again, and check that the server shows **Connected**.

From the `/mcp` dialog, you can sign in to a server, reconnect it, or turn it off. You can also remove a server saved at local, user, or project scope.

To use servers from `.vscode/mcp.json` or your VS Code profile's `mcp.json` file with Claude, add them in the `/mcp` dialog too.

### Manage plugins

[Plugins](/docs/en/plugins/overview) add [skills](/docs/en/skills), [hooks](/docs/en/hooks-guide), and MCP servers to Claude Code. To install a plugin, type `/plugins` in the [prompt box](#use-the-prompt-box) to open the plugins dialog. Click **Install** on the plugin's row and select a [scope](/docs/en/plugins/install#choose-an-install-scope). From the plugins dialog, you can also [configure or uninstall plugins and manage marketplaces](/docs/en/plugins/install#manage-plugins-in-vs-code).

### Automate browser tasks with Chrome

To have Claude test a web app or read console logs, check the [Claude in Chrome prerequisites](/docs/en/chrome#prerequisites), then type `@browser` and the task in the prompt box. Claude opens new tabs for browser tasks and shares your browser's login state, so it can access any site you're already signed into.

This example has Claude check a local dev server for console errors. Replace the address with your app's:

```text wrap theme={null}
@browser go to localhost:3000 and check the console for errors
```

To check or manage the connection to Chrome, type `/chrome` in the prompt box. See [when Claude asks before a browser action](/docs/en/chrome#permission-prompts-in-vs-code-sessions).

## Related resources

* [Settings and shortcuts](/docs/en/vs-code-settings): move the chat panel or find a shortcut
* [Troubleshoot the VS Code extension](/docs/en/vs-code-troubleshooting): look up an error or symptom