# VS Code extension settings and shortcuts
Source: https://code.claude.com/docs/en/vs-code-settings

Reference for Claude Code VS Code extension settings, commands, and shortcuts, plus using the CLI with VS Code and uninstalling.

This page covers the settings, commands, and keyboard shortcuts for the [VS Code extension](/docs/en/vs-code), and how to use it with the Claude Code CLI. To open the extension's settings, press `Cmd+,` (Mac) or `Ctrl+,` (Windows/Linux) in VS Code and search for "Claude Code".

Permission rules, hooks, and environment variables are [Claude Code settings](/docs/en/settings) that the extension shares with the CLI. Set them in `~/.claude/settings.json`, [share them with your team](/docs/en/settings#share-settings-with-your-team), or set them for an organization with [managed settings](/docs/en/managed-settings).

## Change common settings

You can change the VS Code extension's design, location, and font, and what it sends or suggests.

### Turn the New Look setting on or off

The **New Look** setting changes the design of the [chat panel](/docs/en/vs-code-guide#use-the-chat-panel) and the [sessions list](/docs/en/vs-code-guide#resume-past-conversations). It's on by default if you first installed the VS Code extension at version 2.1.339 or later in an up-to-date VS Code desktop app.

To check which design a window shows, type `/` in the [prompt box](/docs/en/vs-code-guide#use-the-prompt-box). If you see a **Turn off new look** entry, that window has New Look on.

To turn the setting on or off, follow these steps with version 2.1.333 or later of the VS Code extension:

**1. Open the New Look setting**

Open the [**New Look** setting](vscode://settings/claudeCode.newLook), or search VS Code's settings for `claudeCode.newLook`. Then select the **User** tab.

**2. Turn the setting on or off**

Check or uncheck the box. Before v2.1.335, select **On** (`true`) or **Off** (`false`) from the setting's dropdown.

**3. Reload the window**

Run **Developer: Reload Window** from the Command Palette in each open window. The chat panel and the sessions list then show the design you chose. If you checked the box and the design doesn't change, update VS Code and the extension, then reload again.

#### Controls that depend on the New Look setting

The following table shows common tasks whose controls differ with the **New Look** setting on and off:

| Task | Setting on | Setting off |
| :- | :- | :- |
| Open past conversations from a conversation's editor tab | **Session history** button | **Session history** button, or the [sessions list](/docs/en/vs-code-guide#resume-past-conversations) if the button is missing |
| Compact the conversation from the [context indicator](/docs/en/vs-code-guide#prompt-box-indicators) | Click the indicator, then click **Compact** | Click the indicator |
| Add a session to a [group](/docs/en/vs-code-guide#organize-sessions-into-groups) from the session's right-click menu | **Move to Group...** | **Add to group** or **New group from session** |
| Configure a plugin from its row in [`/plugins`](/docs/en/plugins/install#manage-plugins-in-vs-code) | **More actions > Configure options** | Gear icon |
| Uninstall a plugin from its row in `/plugins` | **More actions > Uninstall** | Trash icon |

### Choose where the chat panel opens

To choose where the chat panel opens, run one of these commands from the Command Palette:

* **Claude Code: Open in Side Bar**: keep it visible while you work
* **Claude Code: Open in New Tab**: open a new conversation as a tab beside your files

Claude Code then opens in that place by default.

When a conversation's tab opens in a new editor group, the VS Code extension locks that group, so files you open go to another group. To stop the extension from locking new groups, turn off the [`lockEditorGroups` setting](#appearance-settings). Groups that are already locked stay locked until you unlock them.

### Change the chat panel's font

To change the chat panel's font, search VS Code's settings for `chat font`. The chat font settings also style VS Code's built-in chat.

The following table shows what each font setting changes:

| Setting | Applies to |
| - | - |
| [`chat.fontSize`](vscode://settings/chat.fontSize) | Size of the conversation text and the prompt box, in pixels. Code blocks and tool output scale with it. Requires VS Code 1.104 or later |
| [`chat.fontFamily`](vscode://settings/chat.fontFamily) | Font of the conversation text and the prompt box. Requires VS Code 1.104 or later |
| [`chat.editor.fontSize`](vscode://settings/chat.editor.fontSize) | Size of diffs, in pixels. With the [**New Look** setting](#turn-the-new-look-on-or-off) on, a size you set here also applies to code blocks and tool output. Requires Claude Code v2.1.300 or later |
| [`chat.editor.fontFamily`](vscode://settings/chat.editor.fontFamily) | Font of code blocks and tool output |

### Keep selections in excluded or gitignored files out of your messages

By default, the VS Code extension adds the text you select to your message in the chat panel. For these files, it adds at most the file's path, not the selected text:

* Files inside your workspace that match your `files.exclude` or `search.exclude` settings
* Files git ignores, as long as VS Code's `search.useIgnoreFiles` setting and the extension's [`respectGitIgnore` setting](#extension-settings) are both on, which is the default

This filter covers the chat panel only. When you run the [Claude Code CLI](#run-cli-in-vs-code) in VS Code's integrated terminal, Claude can receive text you select in these files. To exclude a file there, see [Editor context the CLI sends](#editor-context-the-cli-sends).

### Use or turn off suggested prompts

After Claude replies, the chat panel can show a suggested next prompt as gray italic text in the empty prompt box. Each suggestion uses a [short background request](/docs/en/interactive-mode#prompt-suggestions) that counts toward your plan's usage limits or API costs.

To use a suggestion, press `Tab`, then send it. To turn suggestions off for new and reopened sessions, uncheck the [`promptSuggestions` setting](#appearance-settings). The setting requires Claude Code v2.1.326 or later.

## VS Code extension settings

To change a Claude Code extension setting, search VS Code's settings for its full name. Each full name starts with `claudeCode.`, as in `claudeCode.useTerminal`. The **Minimum version** columns on this page refer to the extension's version.

### Permission and context settings

These settings control when Claude asks for approval and how it works with your editor's files:

| Setting | Default | Description | Minimum version |
| :- | :- | :- | :- |
| `initialPermissionMode` | - | The [permission mode new conversations start in](/docs/en/permission-modes#switch-permission-modes): `default`, `plan`, `acceptEdits`, or `bypassPermissions`, which needs `allowDangerouslySkipPermissions` on. The `default` value and its alias `manual` select **Manual** mode | - |
| `allowDangerouslySkipPermissions` | `false` | Adds Bypass permissions to the mode selector. Use it only in sandboxes with no internet access. | - |
| `attachOpenFile` | `true` | Add the path of the file that is open in the editor to your messages. When off, the path is added only along with text you select | v2.1.271 |
| `attachSelection` | `true` | Add the text you select in the editor to your messages and show it in the prompt box. When off, you can still [add a selection as an @-mention](/docs/en/vs-code-guide#add-context-to-a-prompt) | v2.1.300 |
| `respectGitIgnore` | `true` | Exclude files that match `.gitignore` patterns from @-mention suggestions for workspace-relative paths and from [selection context in the chat panel](#selected-text-from-excluded-or-ignored-files) | - |
| `autosave` | `true` | Auto-save files before the Read, Edit, and Write tools run | - |
| `showFixActions` | `true` | Show **Fix with Claude Code** on editor errors, warnings, and failed tests. Selecting it puts a fix request in the prompt box | v2.1.331 |

On v2.1.225 or later, VS Code reads `initialPermissionMode` from your user settings and ignores workspace values. In a WSL, SSH, or dev container window, set it in VS Code's remote settings.

### Appearance settings

These settings control where Claude opens and what the chat panel shows:

| Setting | Default | Description | Minimum version |
| :- | :- | :- | :- |
| `newLook` | [Varies by install](#turn-the-new-look-on-or-off) | Switch the design of the chat panel and the sessions list. Requires a window reload | v2.1.333 |
| `useTerminal` | `false` | Launch Claude in terminal mode instead of the chat panel | - |
| `preferredLocation` | `panel` | Where Claude opens: `sidebar` or `panel` (editor tab) | - |
| `lockEditorGroups` | `true` | [Lock the editor groups Claude starts for its tabs](#choose-where-claude-lives), so files you open while a Claude tab is focused go to another group | v2.1.274 |
| `openSessionsInActiveGroup` | `false` | When no editor group has Claude tabs, use the active group for tabs you open from the sessions list | v2.1.335 |
| `focusView` | `false` | Hide tool calls, tool results, and thinking behind expandable rows. On v2.1.225 or later, Claude's latest to-do list stays visible | v2.1.221 |
| `scrollToBottomOnSend` | `true` | Scroll the conversation to the bottom when you send a message. When off, the conversation stays where you left it | v2.1.275 |
| `pinPrompt` | `true` | Keep your message pinned at the top while you scroll through Claude's reply | v2.1.330 |
| `showMessageTimestamps` | `true` | Show when each message was sent. With the [**New Look** setting](#turn-the-new-look-on-or-off) on, most timestamps appear on hover | v2.1.284 |
| `promptSuggestions` | `true` | Show a [suggested next prompt](#use-or-turn-off-suggested-prompts) in the prompt box after Claude replies | v2.1.326 |
| `contextUsageThreshold` | `50` | Show the context indicator when context usage exceeds this percentage | v2.1.330 |
| `spinnerVerbs` | `{"mode": "append", "verbs": []}` | Set the verbs the conversation spinner rotates through while a turn runs, with the same `mode` and `verbs` fields as the CLI's [`spinnerVerbs`](/docs/en/settings-reference#spinnerverbs). | - |
| `hideOnboarding` | `false` | Hide the onboarding checklist (graduation cap icon) | - |

### Keyboard and session settings

These settings control keyboard shortcuts, notifications, and what happens to idle or interrupted sessions:

| Setting | Default | Description | Minimum version |
| :- | :- | :- | :- |
| `useCtrlEnterToSend` | `false` | Use Ctrl/Cmd+Enter instead of Enter to send prompts | - |
| `escapeStopsClaude` | `true` | Stop Claude mid-turn with `Esc`. When off, click **Stop** instead. `Esc` still closes menus and declines permission requests and questions | v2.1.330 |
| `enableNewConversationShortcut` | `false` | Enable Cmd/Ctrl+N to start a new conversation | - |
| `enableReopenClosedSessionShortcut` | `true` | Use Cmd/Ctrl+Shift+T to [reopen the most recently closed Claude session tab](#vs-code-commands-and-shortcuts). | - |
| `archiveInactiveSessions` | `14` | [Archive a session automatically](/docs/en/vs-code-guide#archive-or-restore-a-session) after this many days without activity: `1`, `2`, `7`, or `14`. Set `0` to turn it off | v2.1.265 |
| `continueAfterReload` | `true` | After a window reload, Claude [continues the step that was interrupted](/docs/en/vs-code-guide#continue-conversations-after-a-reload) in the restored session | v2.1.274 |
| `systemNotifications` | `false` | Get a notification from your operating system when Claude finishes or needs your answer while you're in another window. Requires the [**New Look** setting](#turn-the-new-look-on-or-off) to be on | v2.1.354 |

### Startup settings

These settings control how the VS Code extension starts Claude Code:

| Setting | Default | Description |
| :- | :- | :- |
| `environmentVariables` | `[]` | Set environment variables for chat panel sessions, as a list of objects with `name` and `value` fields |
| `usePythonEnvironment` | `true` | Activate the workspace's Python environment when running Claude. Requires the Python extension. |
| `disableLoginPrompt` | `false` | Skip authentication prompts (for third-party provider setups) |
| `claudeProcessWrapper` | - | Executable used to launch the Claude process. The bundled binary path is passed as the first argument when present. Set this to a separately installed `claude` binary if the extension build doesn't include one for your platform. |

If you set the [`CLAUDE_CONFIG_DIR`](/docs/en/env-vars) variable in the `environmentVariables` setting, use an absolute path. The extension doesn't expand `~` and ignores a relative value.

#### Run your own Claude Code binary

To run your own `claude` binary in the chat panel when the VS Code extension bundles one, set `claudeProcessWrapper` to a binary from Claude Code v2.1.339 or later. Setting it also changes other behavior. For example, conversations can start in a different [permission mode](/docs/en/permission-modes#switch-permission-modes), and [terminal and tab access](/docs/en/vs-code-troubleshooting#troubleshoot-access-to-your-terminal-and-tabs) is unavailable.

An earlier binary reads the bundled binary path as a prompt and can fail with `unknown option` errors. To use an earlier binary on macOS or Linux, set `claudeProcessWrapper` to an executable shell script that drops its first argument and passes the rest to that binary.

## Use the prompt box's command menu

To run a command or change how Claude Code is set up, type `/` in the [prompt box](/docs/en/vs-code-guide#use-the-prompt-box) and select an entry from the command menu. Entries with a terminal icon open in VS Code's integrated terminal.

This table lists some of the entries that let you customize Claude Code, with the VS Code extension version each requires:

| Entry | What you can do | Minimum version |
| :- | :- | :- |
| **Slash commands** | Browse, filter, and run commands such as `/usage` or [`/remote-control`](/docs/en/remote-control) | v2.1.257 |
| `/skills` | Change a [skill's visibility](/docs/en/skills#override-skill-visibility-from-settings) | v2.1.280 |
| **Instructions** | Open or create the [CLAUDE.md files](/docs/en/memory#claude-md-files) Claude reads | v2.1.274 |
| **Memory** | Turn [auto memory](/docs/en/memory#auto-memory) on or off. While it's on, read, edit, or delete saved memories | v2.1.274, or v2.1.275 to read, edit, or delete |
| **Output styles** | Pick an [output style](/docs/en/output-styles) or build a custom one | v2.1.257, or v2.1.261 to build |
| **Permissions** | View the session's Allow, Ask, and Deny [permission rules](/docs/en/permissions). Add or remove rules in your user, project, or local settings. You can't edit rules from other sources, such as managed settings or approvals made for this session only | v2.1.269 |
| **Hooks** | View the session's [hooks](/docs/en/hooks) by event. Add, edit, or remove hooks saved in your user, project, and local settings files. You can't edit hooks from other sources, such as managed settings or plugins | v2.1.269 |
| **Sandbox** | See whether Claude's Bash commands run [sandboxed](/docs/en/sandboxing), switch the sandbox mode, and add [excluded commands](/docs/en/settings-reference#sandbox-excludedcommands) | v2.1.280 |
| **Enable Remote Control for all sessions** | [Connect sessions to Remote Control automatically](/docs/en/remote-control#enable-remote-control-for-all-sessions). The change also applies to sessions already open in VS Code, and turning it off disconnects them | v2.1.203, or v2.1.261 for sessions in your other VS Code windows |

## VS Code commands and shortcuts

These tables list common commands, their keyboard shortcuts, and the VS Code extension version each requires. To run most commands by name, open the Command Palette with `Cmd+Shift+P` (Mac) or `Ctrl+Shift+P` (Windows/Linux), then type "Claude Code". If a shortcut requires Claude to be focused, run the **Focus Input** command from the editor to move focus to the [prompt box](/docs/en/vs-code-guide#use-the-prompt-box) before you press the shortcut.

### Commands to open and navigate Claude Code

These commands open Claude Code, move your focus, or change the view:

| Command | Shortcut | Description | Minimum version |
| :- | :- | :- | :- |
| Focus Input | `Cmd+Esc` (Mac) / `Alt+Y` (Windows) / `Ctrl+Esc` (Linux) | Toggle focus between editor and Claude | - |
| Open in New Tab | `Cmd+Shift+Esc` (Mac) / `Shift+Alt+Y` (Windows) / `Ctrl+Shift+Esc` (Linux) | Open a new conversation as an editor tab | - |
| Open in New Window | - | Open a new conversation in a separate window | - |
| Open in Side Bar | - | Open Claude in the sidebar. To prefill a new conversation on Claude Code v2.1.330 or later, bind a key to `claude-vscode.sidebar.open` with `"args": { "prompt": "Review this file" }` | - |
| Open in Terminal | - | Open Claude in [terminal mode](#switch-to-terminal-mode) | - |
| Focus Last Message | - | Move keyboard focus to the chat panel's newest message or a waiting permission prompt | v2.1.268 |
| Go to Previous Prompt, Go to Next Prompt | `Cmd+Option+Up`, `Cmd+Option+Down` (Mac) / `Ctrl+Alt+Up`, `Ctrl+Alt+Down` (Windows/Linux) | Scroll the conversation to your previous or next prompt. The shortcuts require Claude to be focused. Requires Claude Code v2.1.339 or later with the [**New Look** setting](#turn-the-new-look-on-or-off) on | v2.1.339 |
| Toggle Focus View | `Ctrl+Option+F` (Mac) / `Ctrl+Alt+F` (Windows/Linux) | Hide or show tool activity in the conversation. The shortcut requires a visible chat panel | v2.1.221 |

On Windows, `Alt+Y` and `Shift+Alt+Y` require extension version 2.1.335 or later. If your VS Code window on Windows is connected to WSL, an SSH host, or a dev container, use `Alt+Y` and `Shift+Alt+Y` there too.

### Commands for prompts and edits

These commands add to your prompt or act on Claude's edits:

| Command | Shortcut | Description | Minimum version |
| :- | :- | :- | :- |
| Insert @-Mention Reference | `Option+K` (Mac) / `Alt+K` (Windows/Linux) | Insert a reference to the current file and selection (requires editor to be focused) | - |
| Add Cell to Chat | - | Add a notebook cell, its text output or error, and an @-mention of the notebook to the prompt box | v2.1.331 |
| Resolve Merge Conflicts | - | Put a conflict-resolution request in the prompt box. Click this command's button in a conflicted file's **Editor Toolbar** or on Source Control's **Merge Changes** | v2.1.331 |
| `claude-vscode.toggleDictation` | `Cmd+D` (Mac) / `Ctrl+D` (Windows/Linux) | Start or stop [voice dictation](/docs/en/voice-dictation). The shortcut requires Claude to be focused. This command isn't in the Command Palette | - |
| Accept Change at Cursor | - | Accept the change at the cursor while [reviewing a proposed edit](/docs/en/vs-code-guide#review-a-proposed-edit) one change at a time | v2.1.275 |
| Reject Change at Cursor | - | Revert the change at the cursor while reviewing a proposed edit one change at a time | v2.1.275 |
| Review Session Changes | - | Open a read-only diff tab of the files Claude edited in this session. The tab omits some files, such as those changed only by shell commands. Not available in [terminal mode](#switch-to-terminal-mode). Requires Claude Code v2.1.334 or later | v2.1.334 |

### Commands for sessions, logs, and sign-out

These commands manage your sessions and the VS Code extension:

| Command | Shortcut | Description | Minimum version |
| :- | :- | :- | :- |
| New Session | `Cmd+N` (Mac) / `Ctrl+N` (Windows/Linux) | Start a new conversation. Requires Claude to be focused and `enableNewConversationShortcut` set to `true` | - |
| Reopen Closed Session | `Cmd+Shift+T` (Mac) / `Ctrl+Shift+T` (Windows/Linux) | Reopen the Claude session tab you last closed. If the last tab you closed was a file, the shortcut reopens that file | - |
| Next Session, Previous Session | - | Switch to the session below or above the current session in [Session history](/docs/en/vs-code-guide#resume-past-conversations). Requires Claude Code v2.1.339 or later with the [**New Look** setting](#turn-the-new-look-on-or-off) on | v2.1.339 |
| Rename Session Tab | - | Rename the session in the active Claude tab | v2.1.257 |
| Add Session Tab to Group | - | Add the session in the active Claude tab to a [session group](/docs/en/vs-code-guide#organize-sessions-into-groups) you pick or create | v2.1.257 |
| Mark Session as Unread | - | Mark the session in the active Claude tab as unread in the sessions list | v2.1.257 |
| Show Logs | - | View extension debug logs | - |
| Logout | - | Sign out of your Anthropic account | - |

## Use a screen reader

The chat panel works with screen readers without any setup, on VS Code extension version 2.1.236 or later. For the terminal interface, turn on the Claude Code CLI's separate [screen reader mode](/docs/en/accessibility).

Your screen reader announces these events in the chat panel:

* **Replies**: each reply once it's complete, with code blocks summarized as a line count
* **Requests**: permission prompts, questions from Claude, and plans ready for your review
* **Status changes**: for example, when Claude starts working, is ready for input, or queues your message
* **Errors and consent prompts**: errors in the conversation, the [usage-credits consent prompt](/docs/en/model-config#fable-and-usage-credits), and the [flagged-request prompt](/docs/en/model-config#ask-before-switching)

### Move through a conversation with a screen reader

You can move through the conversation in these ways:

* **Jump between turns**: use heading navigation. Each prompt and its reply has a hidden heading labeled with the prompt that started it.
* **Read at your own pace**: press `Tab` until focus reaches the conversation.
* **Go to the newest message or a waiting permission prompt**: run **Claude Code: Focus Last Message** from the Command Palette.

### Use the keyboard to change where an approval is saved

Some permission prompt options save your approval, and the option's label says where, such as "all projects" or "this session". To change that from the keyboard, focus the option and press the `Left` or `Right` arrow key. Requires Claude Code v2.1.268 or later.

## Connect the Claude Code CLI, scripts, and links to VS Code

You can connect the Claude Code CLI to VS Code or open a conversation from a script or link.

### VS Code extension vs. Claude Code CLI

Claude Code also comes as a command-line interface (CLI) that you run in a terminal. The VS Code extension and the CLI share your conversation history and [Claude Code settings](/docs/en/settings), so you can start a task in one and continue it in the other.

Some [commands](/docs/en/commands) and the [`!` shell shortcut](/docs/en/interactive-mode#shell-mode-with-prefix) are available only in the CLI. To use them, [run the CLI in VS Code's terminal](#run-cli-in-vs-code).

### Run the Claude Code CLI with VS Code

The VS Code extension's copy of Claude Code is for the chat panel and doesn't add the `claude` command to your terminal. To run `claude` in any terminal, including VS Code's, install the [standalone CLI](/docs/en/setup). If your shell still can't find the command, [verify your PATH](/docs/en/troubleshoot-install#verify-your-path).

When the CLI is connected to the extension, diffs open in the editor and Claude can read VS Code's errors and warnings. How you connect depends on the terminal:

* **VS Code's integrated terminal**: with the extension installed, open the terminal with `` Ctrl+` ``, and run `claude`. The CLI connects automatically.
* **An external terminal**: run `claude` in the folder that's open in VS Code, type `/ide`, and select VS Code.

If you type `/ide` and see `No available IDEs detected`, check that the extension is installed and that the folder where you ran `claude` is open in VS Code.

#### Continue a chat panel conversation in the CLI

To continue a [chat panel](/docs/en/vs-code-guide#use-the-chat-panel) conversation in the CLI, run `claude --resume` in the folder where you started the conversation, then select the conversation.

#### Switch to terminal mode

You can have the [Claude icon](/docs/en/vs-code#get-started) in the editor open the CLI instead of the chat panel. To set this up, open the [**Use Terminal** setting](vscode://settings/claudeCode.useTerminal), or search VS Code's settings for `claudeCode.useTerminal`, and check the box. Requires the [standalone CLI](/docs/en/setup).

### How the Claude Code CLI connects to VS Code

The CLI connects to VS Code through a local [MCP](/docs/en/mcp) server named `ide`, which the VS Code extension runs. You don't configure it, so it's hidden from `/mcp`. To review it, see [what the CLI sends](#editor-context-the-cli-sends) and [how the connection is secured](#ide-server-connection-security). If your organization allowlists MCP tools with a [`PreToolUse` hook](/docs/en/hooks#pretooluse), account for [this server's tools](#ide-server-tools) in the hook.

#### Editor context the CLI sends

While the CLI is connected, it sends your editor selection and the active file's path with each prompt. The CLI's transcript shows `⧉ Selected N lines from <file>` when a selection is included. You can limit what it sends:

* **All files**: turn off both the [**Attach Selection** and **Attach Open File** settings](/docs/en/vs-code-guide#keep-your-selection-and-open-file-out-of-your-messages).
* **Sensitive files**: to exclude a sensitive file such as `.env`, add a [`Read` deny rule](/docs/en/permissions#read-and-edit) for its path. Claude Code applies the rule to the selected text and the open-file notice on a best-effort basis.

#### Connection security for the IDE MCP server

**Transport and authentication.** The server binds to `127.0.0.1` on a random port in the range 10000–65535, and the port is not configurable. The transport and the auth token work as follows:

* **Transport**: unencrypted `ws://`. Because the socket is loopback-only, any process that could capture the traffic can also read the token from the lock file, so TLS would not add protection.
* **Auth token**: each extension activation generates a fresh random auth token and writes it to a lock file at `~/.claude/ide/<port>.lock`. The CLI must present the token as the `X-Claude-Code-Ide-Authorization` header to connect.
* **Lock file permissions**: on macOS and Linux, the lock file has `0600` permissions, so only the user running VS Code can read it. If you start VS Code with `CLAUDE_CONFIG_DIR` in its environment, the lock file is written to `$CLAUDE_CONFIG_DIR/ide/` instead.

#### Tools on the IDE MCP server

**Tools exposed to the model.** Only two of the server's tools are visible to the model. The CLI filters out the rest before the tool list reaches Claude.

| Tool name (as seen by hooks) | What it does | Read-only |
| - | - | - |
| `mcp__ide__getDiagnostics` | Returns language-server diagnostics: the errors and warnings in VS Code's Problems panel. Optionally scoped to one file. | Yes |
| `mcp__ide__executeCode` | Runs Python code in the active Jupyter notebook's kernel. You [confirm each run](#confirm-notebook-cell-runs). | No |

The `mcp__ide__executeCode` tool needs an active notebook, a Python kernel, and the Jupyter extension, `ms-toolsai.jupyter`.

#### Match the VS Code diagnostics tools in hooks and permission rules

Claude reads VS Code's errors and warnings with a different tool in the CLI and in the chat panel. To cover both in a hook or permission rule, name `mcp__ide__getDiagnostics` for the CLI and `mcp__claude-vscode__getDiagnostics` for the chat panel. The chat panel's tool requires Claude Code v2.1.285 or later.

This `~/.claude/settings.json` example blocks both diagnostics tools with [deny rules](/docs/en/permissions#mcp):

```json theme={null}
{
  "permissions": {
    "deny": [
      "mcp__ide__getDiagnostics",
      "mcp__claude-vscode__getDiagnostics"
    ]
  }
}
```

#### Confirm Jupyter notebook cell runs

**Jupyter execution always asks first.** `mcp__ide__executeCode` can't run anything silently. Each call goes through these steps:

1. The code appears as a new cell at the end of the active notebook.
2. A Quick Pick menu asks you to select **Execute** or **Cancel**. If you cancel or press `Esc`, nothing runs.

The Quick Pick confirmation is separate from `PreToolUse` hooks. An allowlist entry for `mcp__ide__executeCode` lets Claude *propose* running a cell; the Quick Pick inside VS Code is what lets it *actually* run.

### Open a Claude Code tab from other tools

To open a Claude Code tab from a shell alias or script, open the URL `vscode://anthropic.claude-code/open`. The tab opens in the focused VS Code window, and VS Code starts first if it isn't running.

These commands open the URL from your shell:

> [tab] macOS
>
> ```bash theme={null}
> open "vscode://anthropic.claude-code/open"
> ```

> [tab] Linux
>
> ```bash theme={null}
> xdg-open "vscode://anthropic.claude-code/open"
> ```

> [tab] Windows PowerShell
>
> ```powershell theme={null}
> Start-Process "vscode://anthropic.claude-code/open"
> ```

> [tab] Windows CMD
>
> ```cmd theme={null}
> start "" "vscode://anthropic.claude-code/open"
> ```

The URL takes two optional query parameters:

| Parameter | Description |
| - | - |
| `prompt` | Text to pre-fill in the prompt box. Must be URL-encoded. The prompt is pre-filled but not submitted automatically. |
| `session` | [ID of a session](/docs/en/headless#continue-conversations) to resume, from the folder open in VS Code. If the session isn't found, a fresh conversation starts. |

For example, this URL opens a tab with "review my changes" in the prompt box:

```text theme={null}
vscode://anthropic.claude-code/open?prompt=review%20my%20changes
```

### Share a plugin install link

To send someone straight to installing a specific [plugin](/docs/en/plugins/overview), give them the VS Code extension's `install-plugin` URL. Opening it launches or focuses VS Code, opens the chat panel, and opens the plugins dialog on that plugin's scope choice. Nothing installs until the person picks a scope. If the plugin's marketplace isn't configured in their Claude Code yet, the dialog first asks them to add it.

This example links to the `code-review` plugin in Anthropic's official marketplace. Replace the `plugin` and `marketplace` values with your plugin's:

```text theme={null}
vscode://anthropic.claude-code/install-plugin?plugin=code-review&marketplace=anthropics/claude-plugins-official
```

The `install-plugin` URL takes these query parameters:

| Parameter | Description |
| - | - |
| `plugin` | The plugin's name as its marketplace lists it. Required. |
| `marketplace` | The marketplace's [source](/docs/en/plugins/install#add-a-marketplace): a GitHub `owner/repo`, an `https://` URL, or a git SSH address such as `git@github.com:owner/repo.git`. Defaults to `anthropics/claude-plugins-official` when omitted. |

If a link fails with `Invalid plugin installation URL`, check that you set the `marketplace` parameter to the marketplace's source, because the marketplace's name isn't accepted. To pin a marketplace outside the `anthropics` GitHub organization to a branch or tag, add `%23` and the branch or tag name to the end of the `marketplace` value.

On GitHub, put the URL in a code block, because [the link renders as plain text](/docs/en/deep-links#the-link-renders-as-plain-text-instead-of-being-clickable) there.

## Disable or uninstall the VS Code extension

To turn the Claude Code extension off or remove it, open VS Code's Extensions view, select **Claude Code**, and choose an action:

* **Disable**: turn the extension off and keep it installed. To turn it off for the current workspace, select **Disable (Workspace)** from the **Disable** button's dropdown.
* **Uninstall**: remove the extension. Afterward, you can [remove the data it leaves](/docs/en/vs-code-troubleshooting#remove-leftover-data) and [keep the Claude Code CLI from reinstalling it](/docs/en/vs-code-troubleshooting#an-uninstalled-extension-comes-back).

## Related resources

* [CLI reference](/docs/en/cli-reference): commands and flags for `claude`
* [Launch sessions from links](/docs/en/deep-links): open a terminal session from a `claude-cli://` link