# Troubleshoot the VS Code extension
Source: https://code.claude.com/docs/en/vs-code-troubleshooting

Fix the Claude Code VS Code extension when you can't install it, start it, or sign in, or when a button, shortcut, or conversation is missing.

If the [VS Code extension](/docs/en/vs-code) isn't working, first update it in VS Code's Extensions view. Then open the Command Palette with `Cmd+Shift+P` (Mac) or `Ctrl+Shift+P` (Windows/Linux) and run **Developer: Reload Window**.

## Look up an error message

The following table links messages and symptoms to their fixes:

| What you see | Where to go |
| - | - |
| `API Error: 403 Request not allowed` after you sign in | [403 Forbidden after login](/docs/en/troubleshoot-install#403-forbidden-after-login) |
| `Not logged in · Please run /login` | [The chat panel asks you to sign in](#the-panel-asks-you-to-sign-in) |
| You're asked to sign in again after you already signed in | [Not logged in or token expired](/docs/en/troubleshoot-install#not-logged-in-or-token-expired) |
| A message that ends with `managed by your organization and must be completed in the terminal.` | [Sign in to a Claude apps gateway](/docs/en/vs-code#sign-in-to-a-claude-apps-gateway) |
| Cloud provider credentials work in your terminal but not in the VS Code extension | [Bedrock, Agent Platform, or Foundry credentials not loading](/docs/en/troubleshoot-install#bedrock-agent-platform-or-foundry-credentials-not-loading) |
| `SSL certificate verification failed` or `Self-signed certificate detected` | [SSL certificate errors](/docs/en/errors#ssl-certificate-errors) |
| `Claude Code process exited with code 1`, or another code | [Claude Code process exited with code N](/docs/en/errors#claude-code-process-exited-with-code-n) |
| `Claude Code didn’t finish starting in time` / `Claude Code did not finish starting` / `Subprocess initialization did not complete within 60000ms` | [Subprocess initialization did not complete within 60000ms](/docs/en/errors#subprocess-initialization-did-not-complete-within-60000ms) |
| `Could not locate the Claude CLI on PATH` | [Could not locate the Claude CLI on PATH](/docs/en/errors#could-not-locate-the-claude-cli-on-path) |
| `The connection to Claude Code ended. Your message may not have been processed` / `The connection to Claude Code ended before this message completed` | [The connection to Claude Code ended](/docs/en/errors#the-connection-to-claude-code-ended-before-this-message-completed) |
| `The Claude Code program for this computer, the <build> build, could not be found` / `Claude Code couldn’t start. The program for this computer, the <build> build, couldn’t be found` | [The Claude Code program for this computer could not be found](/docs/en/errors#the-claude-code-program-for-this-computer-could-not-be-found) |
| `Couldn’t set the model: Settings file is not valid JSON` / `Failed to set model: Settings file is not valid JSON` | [Fix a broken settings file](/docs/en/settings#fix-a-broken-settings-file) |
| A notice about removed invisible characters when you send a message | Nothing was sent. The cleaned text is back in the prompt box. See [Invisible characters in prompts](/docs/en/interactive-mode#invisible-characters-in-prompts) |
| `Removed 3 invisible characters from the pasted text`, or another count | The text went in without those characters. See [Invisible characters in prompts](/docs/en/interactive-mode#invisible-characters-in-prompts) |
| `The usage fix wasn’t fully sent. Open usage and try again.` after Remote Control connected | [Disconnect Remote Control](/docs/en/remote-control#check-connection-status), then try again |
| `Claude Code couldn’t load` | [The chat panel is blank or couldn't load](#the-chat-panel-is-blank-or-couldn’t-load) |
| `This session is still open somewhere else` | [A conversation is still open somewhere else](#the-conversation-is-still-open-somewhere-else) |
| `was not reopened` / `Something went wrong` | [A conversation freezes or was not reopened](#a-conversation-was-not-reopened) |
| `Dictation error:` / `Couldn’t load cloud sessions` / `Cloud sessions could not be loaded` behind a proxy | [Dictation or the Cloud tab fails behind a TLS-inspecting proxy](#dictation-or-the-web-tab-fails-behind-a-tls-inspecting-proxy) |
| `Feedback is turned off by your organization's policy or this environment's settings.` | [Feedback is turned off](#feedback-is-turned-off) |
| `claude` isn't found in VS Code's integrated terminal | [Run the Claude Code CLI with VS Code](/docs/en/vs-code-settings#run-cli-in-vs-code) |

## A button or command is missing

If you can't find a button or command, check whether it needs the [**New Look** setting](/docs/en/vs-code-settings#turn-the-new-look-on-or-off) or [changes with that setting](/docs/en/vs-code-settings#differences-with-new-look-off). Also update the VS Code extension in the Extensions view, because features and [commands](/docs/en/vs-code-settings#vs-code-commands-and-shortcuts) have minimum versions. The extension's version number matches the version of Claude Code it bundles.

## Fix install, startup, and sign-in problems

These problems can keep you from installing the VS Code extension, opening the [chat panel](/docs/en/vs-code-guide#use-the-chat-panel), or starting a conversation.

### You can't install the VS Code extension

If an [install link](/docs/en/vs-code#install-the-extension) doesn't open your editor, allow your browser to open it when asked. You can also press `Cmd+Shift+X` (Mac) or `Ctrl+Shift+X` (Windows/Linux) in the editor and search for "Claude Code".

If the Claude Code extension isn't listed, download the `.vsix` file for your platform from [Open VSX](https://open-vsx.org/extension/Anthropic/claude-code). Then run **Extensions: Install from VSIX** from the Command Palette.

### Claude icon not visible

If you don't see the [Claude icon](/docs/en/vs-code#get-started) at the top right of the editor or in the Activity Bar on the left, try these checks:

* **Open a file**: the editor's icon appears while a file is open
* **Check workspace trust**: The VS Code extension doesn't work in [Restricted Mode](https://code.visualstudio.com/docs/editor/workspace-trust). If you trust the folder, run **Workspaces: Manage Workspace Trust** from the Command Palette.
* **Check your VS Code version**: open VS Code's **About** dialog and confirm it's 1.94.0 or later
* **Check for conflicts**: temporarily turn off other AI extensions

You can also [open the chat panel from the Status Bar or Command Palette](/docs/en/vs-code-guide#other-ways-to-open-claude-code).

### The chat panel is blank or couldn't load

If the chat panel opens empty, update the VS Code extension to v2.1.309 or later and run **Developer: Reload Window** from the Command Palette. If you then see a `Claude Code couldn’t load` notice, try the steps in the notice.

If the chat panel still doesn't load, run **Claude Code: Show Logs** from the Command Palette and copy the log. Remove anything private from it, then [report the issue](https://github.com/anthropics/claude-code/issues) on the public tracker.

### The chat panel asks you to sign in

An unexpected request to sign in has a different fix in each of these cases:

* **You see `Not logged in · Please run /login`**: sign in on the screen that opens automatically. If no screen opens, run **Developer: Reload Window** from the Command Palette.
* **You set `ANTHROPIC_API_KEY` in your shell**: sign in with your Claude account. To use the key instead, follow these steps:
  1. Install the [standalone CLI](/docs/en/setup).
  2. Run `claude` in that shell and [approve the key](/docs/en/authentication#authentication-precedence).
  3. Quit VS Code and start it from that shell with `code .` so it inherits the variable.

### Claude doesn't respond

If Claude doesn't respond to a prompt, install the [standalone CLI](/docs/en/setup) and run `claude` in your terminal to look for a more detailed error. Then [report the problem](#report-a-problem).

## Fix session problems

These problems appear when you resume a conversation, reload the window, or run [subagents](/docs/en/sub-agents). For a conversation you can't find, see [Find a missing session](/docs/en/vs-code-guide#find-a-missing-session).

### A conversation is still open somewhere else

If you see `This session is still open somewhere else` in place of the prompt box, another Claude Code process has the conversation open. Using a conversation in two places can mix up its messages, so make sure the other process has ended before you click **Open here anyway**:

* **You have it open elsewhere**: exit `claude` in the terminal where it's running, or close the conversation in the other VS Code window.
* **You have nothing else open**: wait about 10 minutes. A process from before the VS Code extension restarted usually ends within that time.

### A resumed conversation is blank at first

When you [resume a past conversation](/docs/en/vs-code-guide#resume-past-conversations) or one [comes back after a reload](/docs/en/vs-code-guide#continue-conversations-after-a-reload), its messages can stay blank while the conversation's Claude Code process starts. After about a second, `Waiting for your plugins…` or `Starting Claude Code…` appears in the empty space.

Wait for the messages. They appear once the process is ready, or after 20 seconds if starting takes longer.

### A conversation freezes or was not reopened

If you see `was not reopened` in a notice after a reload, the conversation failed to finish opening twice in a row, so a new chat opened. The conversation is unchanged. To try again, click **Open it anyway**.

If the chat panel freezes or shows `Something went wrong` while a conversation loads, run **Developer: Reload Window** from the Command Palette. On VS Code extension version 2.1.301 or later, a new chat opens after the conversation fails to load twice.

### Plan mode is off after you resume

If [plan mode](/docs/en/vs-code-guide#review-a-plan) is off after you resume a conversation and you want to keep planning, [switch the permission mode](/docs/en/vs-code-guide#switch-permission-modes) to **Plan** before you send your next message.

When the conversation you resume ended in plan mode, Claude Code restores plan mode. Requires Claude Code v2.1.246 or later. In the following cases, Claude Code restores plan mode only if you switched to plan mode in version 2.1.335 or later of the VS Code extension:

* The extension [chooses the starting permission mode](/docs/en/permission-modes#switch-permission-modes) from the `claudeCode.initialPermissionMode` setting or from the permission mode you selected in an earlier conversation
* You configured the `claudeCode.claudeProcessWrapper` setting
* A [deny rule](/docs/en/permissions#manage-permissions) removes the [`ExitPlanMode`](/docs/en/tools-reference) tool
* The [`permissions.denyInsteadOfPrompting`](/docs/en/settings-reference#permissions-denyinsteadofprompting) setting is on

### Run in background is missing under a subagent

You see the **Run in background** action as soon as Claude starts waiting for a [subagent](/docs/en/sub-agents#run-subagents-in-foreground-or-background) it spawned from the main conversation. Under a command, the action appears after about two seconds.

By default in VS Code, most subagents don't show this action. To see why for one subagent, check which agent it branches from in the [agent map](/docs/en/vs-code-guide#monitor-background-processes):

* **The main agent**: the subagent started in the background, so Claude isn't waiting for it and you can keep working as you are. To have Claude wait for subagents instead, see [Let Claude wait for a subagent](/docs/en/sub-agents#let-claude-wait-for-a-subagent).
* **Another subagent**: the action appears only for subagents the main agent spawned. To end a [nested subagent](/docs/en/sub-agents#let-subagents-spawn-their-own-subagents) early, click its row in the map, then click **Stop agent** on its card. A subagent waiting for it then continues.

## Claude can't see your terminal commands or open tabs

If Claude can't [see your terminal commands or open tabs](/docs/en/vs-code-guide#let-claude-read-your-terminal-commands-and-open-tabs) from the chat panel, check for these common causes:

* **No shell integration**: Claude looks up commands through VS Code's [shell integration](https://code.visualstudio.com/docs/terminal/shell-integration), which isn't available in Command Prompt or in Windows PowerShell under its default execution policy. For terminals without it, [include the output with `@terminal`](/docs/en/vs-code-guide#add-context-to-a-prompt).
* **Attach Open File is off**: Claude can't list your tabs while the [Attach Open File setting](/docs/en/vs-code-guide#keep-your-selection-and-open-file-out-of-your-messages) is off
* **You use a third-party provider or turned off telemetry**: terminal and tab access is unavailable on Amazon Bedrock and in [other sessions that skip feature flags](/docs/en/env-vars#features-that-need-feature-flag-fetching)
* **A process wrapper is set**: terminal and tab access is unavailable when you set the [`claudeProcessWrapper` extension setting](/docs/en/vs-code-settings#startup-settings)

## Fix keyboard shortcuts

A shortcut can fail when your operating system or Claude Code already uses its keys.

### Cmd+Esc does nothing on macOS

On macOS Tahoe and later, the system's Game Overlay uses `Cmd+Esc` by default, so VS Code doesn't receive it. To free the shortcut, go to **System Settings > Keyboard > Keyboard Shortcuts > Game Controllers** and uncheck **Game Overlay**.

Alternatively, rebind the VS Code extension to a different key: open the VS Code [Keyboard Shortcuts editor](https://code.visualstudio.com/docs/configure/keybindings) (`Cmd+K Cmd+S`), search for `Claude Code: Focus Input`, and assign a new binding. If the command appears more than once in the results, assign the same keybinding to each row.

### Ctrl+J adds a new line in the prompt box

To stop `Ctrl+J` from adding a line, [unbind the key](/docs/en/keybindings#unbind-default-shortcuts) in `~/.claude/keybindings.json`, then run **Developer: Reload Window** from the Command Palette. Requires VS Code extension version 2.1.309 or later. If you set the [`CLAUDE_CONFIG_DIR`](/docs/en/env-vars) variable, `keybindings.json` is in that directory.

If you already have the file, add the `"ctrl+j": null` line to the `bindings` object of the entry whose `context` field is `Chat`. If the file has no `Chat` entry, add one.

This example is a whole `keybindings.json` file that unbinds `Ctrl+J`:

```json theme={null}
{
  "bindings": [
    {
      "context": "Chat",
      "bindings": {
        "ctrl+j": null
      }
    }
  ]
}
```

If `Ctrl+J` still adds a line, run **Claude Code: Show Logs**. If the log includes `Ctrl+J in the chat input still inserts a newline`, fix the problem that message names.

## Dictation or the Cloud tab fails behind a TLS-inspecting proxy

If your network's proxy inspects TLS traffic, [voice dictation](/docs/en/voice-dictation) and the [**Cloud** tab](/docs/en/vs-code-guide#resume-cloud-sessions-from-claude-ai) can fail until Claude Code trusts the proxy's certificate. You see messages such as these:

* **Dictation**: `Dictation error: Couldn’t connect to the speech service`, or `Dictation error: WebSocket error:` on earlier versions. To confirm the cause, run **Claude Code: Show Logs** from the Command Palette. Check the newest `WebSocket error` line for a certificate error such as `unable to get local issuer certificate`.
* **Cloud tab**: `Couldn’t load cloud sessions`, `Cloud sessions could not be loaded`, or `Cloud sessions could not be read right now`. You might also see `Your organization's policy could not be checked`. Earlier versions show `Remote server is not connected`.
* **Extension log**, which **Claude Code: Show Logs** opens: `an authority that Claude Code does not trust`

To trust the certificate, follow these steps with VS Code extension version 2.1.307 or later:

**1. Get the certificate**

Ask your IT team for the proxy's root CA certificate as a PEM file.

**2. Point Claude Code at the certificate**

In the `env` block of `~/.claude/settings.json`, set the [`NODE_EXTRA_CA_CERTS`](/docs/en/network-config#custom-ca-certificates) variable to the file's full path, without `~`. On Windows, double each backslash, as in `C:\\certs\\example-ca.pem`.

If your window is connected to WSL, an SSH host, or a dev container, put the certificate file and the setting on that system.

```json ~/.claude/settings.json theme={null}
{
  "env": {
    "NODE_EXTRA_CA_CERTS": "/etc/ssl/certs/example-ca.pem"
  }
}
```

**3. Try again**

Run **Developer: Reload Window**, then start a recording or open the [**Cloud** tab](/docs/en/vs-code-guide#resume-cloud-sessions-from-claude-ai). Click **Reconnect** if it appears.

If the error returns, run **Claude Code: Show Logs** and search for `NODE_EXTRA_CA_CERTS`. If Claude Code can't use the certificate file, the matching line gives the reason.

## Math in a response shows as code instead of an equation

If a response shows LaTeX code such as `\frac{a}{b}` instead of an equation, check that the VS Code extension is version 2.1.301 or later. Then ask Claude to send the formula again by itself as a `$$` block.

## VS Code extension returns after an uninstall

The [Claude Code CLI](/docs/en/vs-code-settings#run-cli-in-vs-code) reinstalls the VS Code extension when you run `/ide` from an external terminal while VS Code is running. Before v2.1.318, starting `claude` in the integrated terminal also reinstalled it.

To stop the CLI from reinstalling the extension, set the [`autoInstallIdeExtension`](/docs/en/settings-reference#autoinstallideextension) key to `false` in `~/.claude.json`, then [uninstall the extension](/docs/en/vs-code-settings#uninstall-the-extension) again.

## Remove data after you uninstall the VS Code extension

Uninstalling the extension leaves Claude Code's data on your computer, including:

* Sessions in `~/.claude/projects`, which the CLI also reads. To delete one project's sessions and related local data, run [`claude purge`](/docs/en/claude-directory#clear-local-data), which needs the [standalone CLI](/docs/en/setup).
* Settings in `~/.claude/settings.json`, which the CLI also reads. To remove a setting, delete its key from that file.
* `claudeCode.*` settings in your VS Code user settings. To remove them, run **Preferences: Open User Settings (JSON)** from the Command Palette and delete the `claudeCode.*` lines.
* Your saved [login](/docs/en/authentication#credential-management), which the CLI also uses. To remove it, type `/logout` in the prompt box before you uninstall, or run `claude auth logout` from the standalone CLI at any time. When you log out, you also lose saved MCP server logins and plugin secrets.

To remove your [bookmarks](/docs/en/vs-code-guide#work-with-responses) and each session's saved permission mode, delete the extension's storage directory for your platform.

These commands delete the directory for a local VS Code window:

> [tab] macOS
>
> ```bash theme={null}
> rm -rf ~/Library/"Application Support"/Code/User/globalStorage/anthropic.claude-code
> ```

> [tab] Linux
>
> ```bash theme={null}
> rm -rf ~/.config/Code/User/globalStorage/anthropic.claude-code
> ```

> [tab] Windows PowerShell
>
> ```powershell theme={null}
> Remove-Item -Recurse -Force "$env:APPDATA\Code\User\globalStorage\anthropic.claude-code"
> ```

## Report a problem

To report a bug, click `/` in the prompt box and click **Report a problem** in the [command menu](/docs/en/vs-code-settings#command-menu). You can also type `/bug` or `/feedback` with an optional description that prefills the report. When you submit the report and you're signed in to Anthropic on a first-party connection, Claude Code sends it to Anthropic. Requires Claude Code v2.1.229 or later.

On a third-party provider, or without Anthropic credentials, nothing is sent. The report dialog says so before you write. Submitting saves the report as a [local archive under `~/.claude/feedback-bundles/`](/docs/en/data-usage#telemetry-services) with known API key and token patterns redacted. Saving the report on your computer requires Claude Code v2.1.284 or later. Send the archive to your Anthropic account representative or attach it to a support request.

### Feedback is turned off

If your organization's policy turns product feedback off, **Report a problem** doesn't appear in the [command menu](/docs/en/vs-code-settings#command-menu). The `/bug` and `/feedback` commands show a `Feedback is turned off by your organization's policy or this environment's settings.` notice instead of opening the report. With Claude Code v2.1.284 or later, if you set the `DISABLE_FEEDBACK_COMMAND` or `CLAUDE_CODE_DISABLE_NONESSENTIAL_TRAFFIC` environment variable, feedback is also turned off and opening the report shows that notice instead.

## Related resources

* [Troubleshoot installation and login](/docs/en/troubleshoot-install): install and sign-in errors
* [Error reference](/docs/en/errors): other error messages
* [GitHub issues](https://github.com/anthropics/claude-code/issues): search for or file a bug