# Get started with Claude Code in the cloud
Source: https://code.claude.com/docs/en/web-quickstart

Run Claude Code in the cloud from your browser or phone. Connect a GitHub repository, submit a task, and review the PR without local setup.

> [!NOTE]
>
> Cloud sessions are available on Pro, Max, Ultra, and Team plans, and for Enterprise users with [a seat that includes Claude Code](https://support.claude.com/en/articles/11845131-use-claude-code-with-your-team-or-enterprise-plan).

A cloud session runs Claude Code on cloud infrastructure, Anthropic-managed by default. This quickstart starts one from [claude.ai/code](https://claude.ai/code) in your browser. You can also start one from the Claude mobile app, the Desktop app, or your terminal with `claude --cloud`.

Claude clones the [GitHub repository](#connect-github) you select into an isolated virtual machine, makes changes, and pushes a branch for you to review. Sessions persist across devices, so a task you start on your laptop is ready to review from your phone later. Each session counts toward your plan's usage limits alongside the rest of your Claude and Claude Code usage, and there's no separate charge for the cloud VM.

Cloud sessions work well for:

* **Parallel tasks**: run several independent tasks at once, each in its own session and branch, without managing multiple worktrees
* **Repos you don't have locally**: Claude clones the repo fresh every session, so you don't need it checked out
* **Tasks that don't need frequent steering**: submit a well-defined task, do something else, and review the result when Claude is done
* **Code questions and exploration**: understand a codebase or trace how a feature is implemented without a local checkout

For work that needs your local config, tools, or environment, running Claude Code locally or using [Remote Control](/docs/en/remote-control) is a better fit.

## How sessions run

The steps below describe Anthropic-hosted sessions. In a [self-hosted environment](/docs/en/self-hosted-environments), the clone and everything after it run on your organization's own runners, where network boundaries, setup, and push behavior are operator-configured. When you submit a task:

1. **Clone and prepare**: your repository is cloned to an Anthropic-managed VM, and your [setup script](/docs/en/cloud-environments#setup-scripts) runs if configured.
2. **Configure network**: internet access is set based on your environment's [access level](/docs/en/cloud-environments#access-levels).
3. **Work**: Claude analyzes code, makes changes, runs tests, and checks its work. You can watch and steer throughout, or step away and come back when it's done.
4. **Push the branch**: when Claude reaches a stopping point, it pushes its branch to GitHub. You review the diff, leave inline comments, create a PR, or send another message to keep going.

PR creation and further edits all happen within the same conversation.

## Compare ways to run Claude Code

Claude Code behaves the same everywhere. What changes is where the session runs and whether your local configuration is available:

| | Cloud session | Local session | Local session with [Remote Control](/docs/en/remote-control) |
| :- | :- | :- | :- |
| **Code runs on** | Cloud VM, Anthropic-managed by default | Your machine | Your machine |
| **You start it from** | claude.ai/code, the Claude mobile app, the Desktop app with **Cloud** selected, or `claude --cloud` | Your terminal, your IDE, or the Desktop app with **Local** selected | Your terminal, the VS Code extension, the Desktop app, or [your phone or browser](/docs/en/remote-control#start-a-new-session-from-your-phone-or-browser) |
| **You chat from** | claude.ai, the mobile app, or the Desktop app | Where you started it | claude.ai or the mobile app, as well as where you started it |
| **Uses your local config** | No, repo only | Yes | Yes |
| **Requires GitHub** | Yes for a GitHub repository, unless `--cloud` [bundles your local repo](/docs/en/claude-code-on-the-web#send-local-repositories-without-github) | No | No |
| **Keeps running if you disconnect** | Yes | No | While the session stays open on your machine |
| **[Permission modes](/docs/en/permission-modes)** | Accept edits, Plan, Auto | All modes in the terminal; see [Switch permission modes](/docs/en/permission-modes#switch-permission-modes) for the IDE and Desktop app | Manual, Accept edits, Plan, or Auto from claude.ai and the mobile app |
| **Network access** | Configurable per environment | Your machine's network | Your machine's network |

See the [terminal quickstart](/docs/en/quickstart), [Desktop app](/docs/en/desktop), or [Remote Control](/docs/en/remote-control) docs to set up local sessions.

## Connect GitHub

Connecting GitHub is a one-time step. If you already use the GitHub CLI, you can [do this from your terminal](#connect-from-your-terminal) instead of the browser.

> [!NOTE]
>
> On Team and Enterprise plans, connecting github.com in the browser works only after an [Owner](/docs/en/server-managed-settings#access-control) of your Claude organization turns on the GitHub connector at [**Organization settings > Connectors**](https://claude.ai/admin-settings/connectors). Until then, you might see "GitHub access is required for Claude Code cloud sessions" instead of a sign-in button. After the connector is on, reload [claude.ai/code](https://claude.ai/code).

When you connect GitHub in the browser, Claude can also link the GitHub accounts you own to your Claude organization, if they have the [Claude GitHub App](https://github.com/apps/claude) installed. On Team and Enterprise plans, Owners of your Claude organization can [see the linked accounts](/docs/en/admin-setup#connected-github-accounts), including your personal GitHub account.

Follow these steps to connect GitHub in the browser:

**1. Visit claude.ai/code**

Go to [claude.ai/code](https://claude.ai/code) and sign in with your claude.ai account.

**2. Sign in with GitHub**

When claude.ai/code asks you to connect GitHub, continue to GitHub and approve the authorization request.

**3. Install the Claude GitHub App**

A session can clone any public repository. To work in private repositories, [install the Claude GitHub App](https://github.com/apps/claude/installations/new) on each GitHub account or organization that owns them. A GitHub organization owner may need to approve the installation.

If claude.ai/code asks you to install the app and you'd rather do it later, click the **Skip** button.

**4. Set up your Default environment**

A [cloud environment](/docs/en/cloud-environments) is the saved configuration that controls what network access Claude has during sessions and what runs when a session starts. What happens after you connect GitHub depends on your plan:

* **Pro, Max, and Ultra**: you get an environment named **Default** automatically.
* **Team and Enterprise**: in some organizations, claude.ai/code creates **Default** for you. If you see a **Create your first cloud environment** form instead, keep the prefilled name and network access and click the **Create & finish** button to create the **Default** environment.

**Default** uses [**Limited** network access](/docs/en/cloud-environments#access-levels): sessions reach [common package registries](/docs/en/cloud-environments#default-allowed-domains) and other allowlisted domains. See [Installed tools](/docs/en/cloud-environments#installed-tools) for what's available without any configuration.

For a first project, the **Default** environment works as is. To change its network access, add environment variables, or run a [setup script](/docs/en/cloud-environments#setup-scripts) before sessions start, [edit it or create additional environments](/docs/en/cloud-environments#configure-your-environment).

### Connect from your terminal

If you already use the GitHub CLI (`gh`), you can connect GitHub for cloud sessions from your terminal. This requires the [Claude Code CLI](/docs/en/quickstart). On Team and Enterprise plans, `/web-setup` is available only after an Owner turns on [Quick setup](/docs/en/claude-code-on-the-web#quick-setup-for-team-and-enterprise).

When you confirm the `/web-setup` prompt, Claude Code sends your `gh` token to Anthropic. Anthropic stores it encrypted with your claude.ai account, and your cloud sessions use it for GitHub access until it expires or you [remove it](#remove-the-web-setup-token). A cloud session you start yourself can then access any repository that token can access, without the Claude GitHub App.

If you already connected GitHub in the browser, `/web-setup` warns you that continuing replaces that connection for your cloud sessions.

> [!NOTE]
>
> Organizations with [Zero Data Retention](/docs/en/zero-data-retention) enabled can't use `/web-setup` or other cloud session features. Organizations that use [customer-managed encryption keys](https://platform.claude.com/docs/en/manage-claude/cmek) (CMEK) can't start cloud sessions either.
>
> If your organization has the [HIPAA configuration](/docs/en/hipaa-setup) applied, you can't use `/web-setup`. An Owner can turn on cloud sessions once the [unified HIPAA configuration](/docs/en/hipaa-setup#cloud-sessions-and-remote-control-under-the-hipaa-configuration) is applied, so ask an Owner whether it's applied and cloud sessions are on.

If the GitHub CLI isn't installed or isn't authenticated, Claude Code opens the browser onboarding flow instead.

**1. Authenticate with the GitHub CLI**

In your shell, authenticate the GitHub CLI if you haven't already:

```bash theme={null}
gh auth login
```

**2. Sign in to Claude**

In the Claude Code CLI, run `/login` to sign in with your claude.ai account. Skip this step if you're already signed in with a claude.ai account. Authenticating with an API key doesn't count. To check, run `/status` and confirm the **Login method** row shows a claude.ai account.

**3. Run /web-setup**

In the Claude Code CLI, run:

```text theme={null}
/web-setup
```

Confirm the prompt to send your `gh` token to your Claude account. On success, Claude Code prints `Connected as <your-github-username>` and opens [claude.ai/code](https://claude.ai/code) in your browser. If your saved `gh` token renews every few hours, Claude Code v2.1.349 or later skips the prompt and opens a page where you connect GitHub instead.

If you don't have a cloud environment yet, `/web-setup` tries to create the [**Default** environment](/docs/en/cloud-environments#the-default-environment) after sending your token. The new environment has **Limited** network access and no setup script. Open the [environment selector](/docs/en/cloud-environments#configure-your-environment) to check for it, edit it, or add environment variables. Once `/web-setup` completes, you can start cloud sessions from your terminal with [`--cloud`](/docs/en/claude-code-on-the-web#from-terminal-to-cloud) or set up recurring tasks with [`/schedule`](/docs/en/routines).

#### Remove the `/web-setup` token

To remove the `/web-setup` GitHub token from your Claude account, disconnect GitHub at [claude.ai/customize/connectors](https://claude.ai/customize/connectors). Disconnecting deletes the GitHub credentials your cloud sessions use, whether they came from the browser or from `/web-setup`, so cloud sessions lose GitHub access until you connect again. Your local `gh` stays signed in, and the token remains valid on GitHub.

To invalidate the token itself, revoke it on GitHub. If you signed in to `gh` through the browser, the token belongs to the **GitHub CLI** entry under [**Settings > Applications > Authorized OAuth Apps**](https://github.com/settings/applications) on GitHub, and revoking that entry also signs the GitHub CLI out on your machines. Cloud sessions then lose GitHub access until you run `gh auth login` and `/web-setup` again.

## Start a task

With GitHub connected and an environment created, you're ready to submit tasks.

**1. Select a repository and branch**

From [claude.ai/code](https://claude.ai/code) or the Code tab in the Claude mobile app, click the repository selector below the input box and choose a repository for Claude to work in. If the input box at claude.ai/code is in the middle of the window, open the folder menu, the first control under it, then the **Repositories** submenu. You can add multiple repositories to work across them in one session.

At claude.ai/code, to start Claude from a feature branch instead of the default, change the branch in the control after the repository selector. To start without a repository at claude.ai/code, select the **No repository** or **Start from scratch** option in the repository selector.

**2. Choose a permission mode**

The [permission mode control](/docs/en/permission-modes#switch-permission-modes) shows the permission mode the session will run in. At claude.ai/code, select the **Permission mode** option in the input box's **+** menu, then choose a permission mode:

* **Auto**: a classifier reviews Claude's actions instead of asking you. Appears unless your organization turns off [auto mode](/docs/en/permission-modes#eliminate-prompts-with-auto-mode). On claude.ai/code, if it's grayed out, select a model that supports auto mode
* **Accept edits**: Claude can run most shell commands and make most file edits without asking you
* **Plan**: Claude proposes an approach and waits for you to approve it before editing files

Cloud sessions don't offer Manual or Bypass permissions. See the [full list of permission modes](/docs/en/permission-modes#available-modes) for what each one allows.

**3. Describe the task and submit**

Type a description of what you want and press Enter. Be specific:

* Name the file or function: "Add a README with setup instructions" or "Fix the failing auth test in `tests/test_auth.py`" is better than "fix tests"
* Paste error output if you have it
* Describe the expected behavior, not just the symptom

Claude clones the repositories, runs your setup script if configured, and starts working. Each task gets its own session and its own branch, so you don't need to wait for one to finish before starting another.

## Pre-fill sessions

You can prefill the prompt, repositories, and environment for a new session by adding query parameters to the [claude.ai/code](https://claude.ai/code) URL. Use this to build integrations such as a button in your issue tracker that opens Claude Code with the issue description as the prompt.

| Parameter | Description |
| :- | :- |
| `prompt` | Prompt text to prefill in the input box. The alias `q` is also accepted. |
| `repositories` | Comma-separated list of `owner/repo` slugs to preselect. The alias `repo` is also accepted. |
| `environment` | Name or ID of the [environment](#connect-github) to preselect. |

URL-encode each value. The example below opens the form with a prompt and a repository already selected:

```text theme={null}
https://claude.ai/code?prompt=Fix%20the%20login%20bug&repositories=acme/webapp
```

## Review and iterate

When Claude finishes, review the changes, leave feedback on specific lines, and keep going until the diff looks right.

**1. Open the diff view**

After Claude pushes its changes to a branch, the **Changes** card in the panel beside the chat shows the lines added and removed across the session, for example `+42 -18`. Click those counts to open the diff view.

* To show the panel when it's hidden, click **Activity panel** or **Show session rail** in the session's title bar.
  * If you don't see either button, open the title bar's **⋯** menu. Select **View options** or **More > View options**, then select **Show session rail**.
* To compare against another branch or find a missing file, see [Review changes](/docs/en/claude-code-on-the-web#review-changes).

**2. Leave inline comments**

Hover over a line in the diff and click the **+** that appears beside its line number to open a comment box, then type your feedback and press Enter. Send your next message to give Claude the comments. Claude sees each comment with its location.

**3. Create a pull request**

If the **Changes** card is out of view, [show the panel again](/docs/en/claude-code-on-the-web#review-changes). Create a pull request or a draft from the card:

* Click **Create PR**. Claude Code creates the pull request with a generated title and description.
* To open a draft instead, right-click **Create PR**, select **Create draft PR** to change what the button does, then click the button

**4. Keep iterating after the PR**

The session stays live after the PR is created. Paste CI failure output or reviewer comments into the chat and ask Claude to address them. To have Claude monitor the PR automatically, see [Auto-fix pull requests](/docs/en/claude-code-on-the-web#auto-fix-pull-requests).

## Troubleshoot setup

### No repositories appear after connecting GitHub

If you connected GitHub in the browser, a private repository appears only when the Claude GitHub App has access to it. [Install the app](https://github.com/apps/claude/installations/new) on the account or organization that owns the repository and give the app access to that repository, or ask an organization owner to install or approve it.

If you connected with `/web-setup`, sessions reach every repository your `gh` token can access. Run `gh repo view OWNER/REPO` in your shell to check that your GitHub CLI login can see the repository, and run `/web-setup` again if you've switched `gh` accounts since connecting.

### The page only shows a GitHub login button

To work in a GitHub repository in a cloud session, [connect your GitHub account](#connect-github), or run `/web-setup` from your terminal if you use the GitHub CLI. If you'd rather not connect GitHub at all, see [Remote Control](/docs/en/remote-control) to run Claude Code on your own machine and monitor it from your browser or phone.

### "Claude Code isn't available on your account"

Your seat in the selected organization doesn't include Claude Code. If you belong to another organization, click **Switch organization** on that page. Otherwise, ask an Owner of the organization to assign you a [seat that includes Claude Code](https://support.claude.com/en/articles/11845131-use-claude-code-with-your-team-or-enterprise-plan).

### `/web-setup` says "Not signed in to Claude"

If `/web-setup` responds with "Not signed in to Claude. Run /login first.", the CLI doesn't have a valid claude.ai sign-in. This can also happen when a previous sign-in has expired. Run `/login`, sign in with your claude.ai account, then run `/web-setup` again.

### `/web-setup` warns that your token doesn't have the `workflow` scope

If `/web-setup` says your GitHub CLI token doesn't have the `workflow` scope, you can continue, but GitHub can reject some pushes made with that token, such as pushes that change GitHub Actions workflow files. To add the scope, run `gh auth refresh -s workflow` in your shell, then run `/web-setup` again.

### `/web-setup` shows "No commands match" or "Unknown command"

`/web-setup` runs inside the Claude Code CLI, not your shell. Launch `claude` first, then type `/web-setup` at the prompt.

If Claude Code's command menu shows `No commands match "/web-setup"`, or submitting `/web-setup` returns `Unknown command: /web-setup` or says it's unavailable, the command is hidden. The cause is usually that you're authenticated with an API key or third-party provider. Remove any [credential that takes priority over a `/login` sign-in](/docs/en/authentication#authentication-precedence), restart Claude Code, then run `/login` with your claude.ai account.

On Team and Enterprise plans, the command is hidden by default: the [Quick setup toggle](/docs/en/claude-code-on-the-web#quick-setup-for-team-and-enterprise) is off until an Owner turns it on. While it's off, [connect GitHub from the browser](#connect-github) instead.

The command is also hidden in two other cases:

* Your organization's `allow_remote_sessions` policy is off. In this case, submitting `/web-setup` returns [`Cloud sessions are disabled by your organization's policy`](/docs/en/errors#cloud-sessions-are-disabled-by-your-organizations-policy). Before v2.1.268, this case also returned `Unknown command: /web-setup`.
* Your Enterprise organization has [Zero Data Retention](/docs/en/zero-data-retention) enabled, or has the [HIPAA configuration](/docs/en/hipaa-setup) applied.

### "Could not create a cloud environment" or "No cloud environment available" when using `--cloud`

If your organization has [turned off personal environments](/docs/en/cloud-environments#if-your-organization-turned-off-personal-environments), choose an [organization-shared](/docs/en/cloud-environments#organization-shared-environments) or [self-hosted](/docs/en/self-hosted-environments) environment.

Otherwise, cloud session features create a default cloud environment automatically if you don't have one. If you see "Could not create a cloud environment", automatic creation failed. If you see "No cloud environment available", your CLI predates automatic creation. In either case, add an environment from the [environment selector](/docs/en/cloud-environments#configure-your-environment) at [claude.ai/code](https://claude.ai/code).

### Setup script failed

The [setup script](/docs/en/cloud-environments#setup-scripts) exited with a non-zero status, so the session failed to start or started without whatever the script failed to install. If the session started, you can keep working in it.

Common causes:

* A package install failed because the registry isn't in your [network access level](/docs/en/cloud-environments#access-levels). **Limited** with **Allow package managers** checked covers most package managers; **None** blocks their public registries.
* The script references a file or path that doesn't exist in a fresh clone.
* A command that works locally needs a different invocation on Ubuntu.

To debug, add `set -x` at the top of the script to see which command failed. For non-critical commands, append `|| true` so they don't fail the script. After you fix the cause, start a new session so the script runs again. If what failed to start was a run of a [cloud scheduled task](/docs/en/routines), click **Run now** on the task's detail page instead of starting a new session.

### New sessions hang or time out during setup

If new sessions stall on the setup script step or fail with a generic container error before the script finishes, the script is likely exceeding the roughly five-minute time budget for building the [environment cache](/docs/en/cloud-environments#environment-caching). Heavy steps such as pulling large Docker images, syncing full dependency trees, or downloading model weights often push the total over the limit, especially when they run one after another.

To fix this, trim the script so it reliably finishes in under five minutes:

* Run independent installs in parallel with `&` and a final `wait` instead of running them serially.
* Move the largest downloads out of the setup script and into a [SessionStart hook](/docs/en/cloud-environments#setup-scripts-vs-sessionstart-hooks) that launches them in the background, so the session becomes usable while they finish.
* Remove long retry sleeps from the setup script, since a stalled retry loop counts against the budget.

### Session keeps running after closing the tab

Closing the tab or navigating away doesn't stop the session. It continues running in the background until Claude finishes the current task, then idles. From the sidebar, you can [archive a session](/docs/en/claude-code-on-the-web#archive-sessions) to hide it from your list, or [delete it](/docs/en/claude-code-on-the-web#delete-sessions).

## Next steps

These pages cover what you can do after your first task:

* [Use Claude Code in the cloud](/docs/en/claude-code-on-the-web): teleport sessions to your terminal, share sessions, and auto-fix pull requests
* [Configure cloud environments](/docs/en/cloud-environments): network access levels, environment variables, and setup scripts for cloud sessions
* [Cloud scheduled tasks](/docs/en/routines): automate work on a schedule, via API call, or in response to GitHub events
* [CLAUDE.md](/docs/en/memory): give Claude persistent instructions and context that load at the start of every session
* Install the Claude mobile app for [iOS](https://apps.apple.com/us/app/claude-by-anthropic/id6473753684) or [Android](https://play.google.com/store/apps/details?id=com.anthropic.claude) to monitor sessions from your phone. From the Claude Code CLI, `/mobile` shows a QR code for [claude.ai/mobile](https://claude.ai/mobile) that opens the right app store for your phone.