# Orchestrate subagents at scale with dynamic workflows
Source: https://code.claude.com/docs/en/workflows

Dynamic workflows orchestrate many subagents from a script Claude writes and you can rerun. Use them for codebase audits, large migrations, and cross-checked research.

> [!NOTE]
>
> Dynamic workflows are available on all paid plans, with Anthropic API access, and on Amazon Bedrock, Google Cloud's Agent Platform, and Microsoft Foundry. On Pro, turn them on from the Dynamic workflows row in `/config`.

A dynamic workflow is a JavaScript script that orchestrates many [subagents](/docs/en/sub-agents) at once. Claude writes the script for the task you describe, and a runtime executes it in the background while your session stays responsive.

Reach for a workflow when a task needs more agents than one conversation can coordinate, or when you want the orchestration codified as a script you can read and rerun. Examples include a codebase-wide bug sweep, a 500-file migration, a research question that needs sources cross-checked against each other, and a hard plan worth drafting from several independent angles before you commit to one.

## When to use a workflow

[Subagents](/docs/en/sub-agents), [skills](/docs/en/skills), [agent teams](/docs/en/agent-teams), and workflows can all run a multi-step task. The difference is who holds the plan:

| | Subagents | Skills | Agent teams | Workflows |
| :- | :- | :- | :- | :- |
| What it is | A worker Claude spawns | Instructions Claude follows | A lead agent supervising peer sessions | A script the runtime executes |
| Who decides what runs next | Claude, turn by turn | Claude, following the prompt | The lead agent, turn by turn | The script |
| Where intermediate results live | Claude's context window | Claude's context window | A shared task list | Script variables |
| What's repeatable | The worker definition | The instructions | The team definition | The orchestration itself |
| Scale | A few delegated tasks per turn | Same as subagents | A handful of long-running peers | Dozens to hundreds of agents per run |
| Interruption | Restarts the turn | Restarts the turn | Teammates keep running | Resumable in the same session |

A workflow moves the plan into code. With subagents, skills, and agent teams, Claude is the orchestrator: it decides turn by turn what to spawn or assign next, and every result goes into a context window. A workflow script holds the loop, the branching, and the intermediate results itself, so Claude's context holds only the final answer.

Moving the plan into code also lets a workflow apply a repeatable quality pattern, not just run more agents: it can have independent agents adversarially review each other's findings before they're reported, or draft a plan from several angles and weigh them against each other, so you get a more trustworthy result than a single pass.

## Run a bundled workflow

The quickest way to see a workflow in action is to run `/deep-research`, the [built-in workflow](#bundled-workflows) Claude Code includes for investigating a question across many sources. You'll see agents work through a set of phases in the background while your session stays free, and get one report at the end instead of a turn-by-turn transcript.

**1. Run the workflow**

Run `/deep-research` with a question you want investigated. It fans out web searches across several angles, fetches and cross-checks the sources it finds, and synthesizes a cited report.

```text wrap theme={null}
/deep-research What changed in the Node.js permission model between v20 and v22?
```

**2. Allow workflows**

Claude Code asks whether to allow the workflow. Select **Yes** to continue. The exact prompt depends on your permission mode. See [Approve the plan before it runs](#approve-the-plan-before-it-runs) for the per-mode options.

**3. Watch progress**

The run starts in the background. Run `/workflows` to open its progress view:

```text wrap theme={null}
/workflows
```

If `/workflows` shows a list of runs instead, select the run you just started and press Enter. The view shows each phase with its agent count. Drill into any phase to see its agents and what each one found. See [Watch the run](#watch-the-run) for the full set of controls.

You can also watch from the task panel below the input box: a one-line progress summary appears there while the run is going. Press the down arrow to focus it, then Enter to expand.

**4. Read the report**

When the run finishes, the report appears in your session. It cites the sources each claim came from, with claims that didn't survive cross-checking already filtered out.

When the verifier agents can't check a claim, such as after a rate limit or API error, the report lists that claim as unverified instead of counting it as refuted.

To run a workflow for your own task, [have Claude write one](#have-claude-write-a-workflow), and once a run does what you wanted you can [save it](#save-the-workflow-for-reuse) as a command of your own.

### Bundled workflows

Claude Code includes `/deep-research` as a built-in workflow:

| Command | What it does |
| :- | :- |
| `/deep-research <question>` | Fans out web searches on a question across several angles, fetches and cross-checks the sources it finds, votes on each claim, and returns a cited report with claims that didn't survive cross-checking filtered out. Requires the [WebSearch tool](/docs/en/tools-reference#websearch-tool-behavior) to be available |

[Workflows you save](#save-the-workflow-for-reuse) yourself become commands the same way and appear in `/` autocomplete alongside the bundled ones.

### Watch the run

Workflows run in the background, so the session stays responsive while agents work. Run `/workflows` at any time to list running and completed workflows, then select one to open its progress view. When the session has only one run, `/workflows` skips the list and opens that run. To stop a running workflow from the list without opening it, select it and press `x`.

The progress view shows each phase with its agent counts. The footer lists the key for each action:

| Key | Action |
| :- | :- |
| `↑` / `↓` | Select a phase or agent |
| `Enter` or `→` | Drill into the selected phase, then into an agent's detail. In the detail, `Enter` expands or collapses it |
| `Esc` or `←` | Back out one level |
| `j` / `k` | Scroll within the agent detail when it overflows |
| `f` | Filter the agent list in the selected phase by status. Press again to cycle |
| `p` | Pause or resume the run |
| `x` | Stop the selected agent, or stop the whole workflow when focus is on the run |
| `r` | Restart the selected running agent |
| `s` | [Save](#save-the-workflow-for-reuse) the run's script as a command |

The agent detail lists the agent's prompt, its recent tool calls, and its result. Each call shows its state, such as still running or failed. When the agent keeps a task list of its own, the detail shows it too, with each task's status.

Press `Enter` to expand the detail. The prompt and result then show in full, and each listed call shows its input and the start of its result.

## Have Claude write a workflow

You can have Claude write a workflow for your task in two ways:

* [Ask for a workflow](#ask-for-a-workflow-in-your-prompt) in your prompt, either in your own words or by including the keyword `ultracode`, and Claude writes one for the task.
* [Let Claude decide with ultracode](#let-claude-decide-with-ultracode): set `/effort ultracode` and Claude plans a workflow for every substantive task in the session.

You can also run a workflow command that already exists: a [bundled workflow](#bundled-workflows) like `/deep-research`, or one you've [saved](#save-the-workflow-for-reuse).

### Ask for a workflow in your prompt

To run a single task as a workflow without changing the session's effort level, include the keyword `ultracode` in your prompt. Asking in your own words, for example "use a workflow" or "run a workflow", also works: Claude treats a direct request as the same opt-in.

```text wrap theme={null}
ultracode: audit every API endpoint under src/routes/ for missing auth checks
```

Claude Code highlights the keyword in your input and Claude writes a workflow script for the task instead of working through it turn by turn. The keyword only chooses how Claude structures the work: the agents' tool calls receive the same permission checks and [sandboxing](/docs/en/sandboxing) as any other tool call in the session.

If the run does what you wanted, you can [save it as a command](#save-the-workflow-for-reuse) afterward. If you already have an orchestrator built another way, such as a folder of subagent prompts or a skill that fans work out, you can point Claude at it and ask for a workflow that does the same thing.

#### Dismiss or turn off the keyword

To use the word `ultracode` without asking for a workflow, skip the keyword for one prompt or turn the keyword off for every prompt:

* **One prompt, as you type**: put the word in backticks.

  For example, this prompt is a regular request to search your files:

  ```text wrap theme={null}
  find every file that mentions `ultracode`
  ```
* **One prompt, already highlighted in your terminal**: press Backspace right after the word, or press `Alt+W`. On macOS, that key is `Option+W` with [Option as Meta](/docs/en/terminal-config#enable-option-key-shortcuts-on-macos).
* **Every prompt**: turn off [**Ultracode keyword trigger**](/docs/en/settings-reference#workflowkeywordtriggerenabled) in `/config`.

#### Where the keyword works

The `ultracode` keyword starts a dynamic workflow only in a prompt you type yourself. You can type it at the interactive prompt, in an IDE extension panel, in a [Remote Control](/docs/en/remote-control) client, or in an Agent SDK application that stamps your keyboard input's [`origin`](/docs/en/agent-sdk/typescript#sdkmessageorigin) as `{ kind: "human" }`. It doesn't start a workflow when it reaches the session another way:

* a prompt passed with `-p`
* a prompt an Agent SDK application sends without stamping it as human input
* a scheduled task prompt
* a webhook payload or pull request comment relayed into the conversation

### Let Claude decide with ultracode

Ultracode is a Claude Code setting that turns on automatic workflow orchestration for the session, at whichever [effort level](/docs/en/model-config#adjust-effort-level) the session runs at. With it on, Claude plans a workflow for each substantive task instead of waiting for you to ask. Turn it on at the Claude Code prompt:

```text wrap theme={null}
/effort ultracode
```

To start a session with ultracode already on, launch with `claude --effort ultracode`, which also sets the effort level to `xhigh`.

To turn it on from the `/effort` slider, press `Tab` to flip the **Ultracode** toggle, then `Enter` to apply it. [Adjust effort level](/docs/en/model-config#adjust-effort-level) lists the routes that turn ultracode on.

With ultracode on, Claude decides when a task warrants a workflow. A single request can turn into several workflows in a row: one to understand the code, one to make the change, and one to verify it. This applies to every task in the session, so each request uses more tokens and takes longer than the same request without a workflow. On a subscription plan those tokens draw on your usage limits, so a session with ultracode on reaches a session or weekly limit sooner than the same work with it off.

Turning ultracode on already opts you in to large runs, so these checks don't apply while it's on:

* The [`Large workflow` warning](#cost) doesn't appear on a workflow run
* The session's [concurrent subagent limit](/docs/en/sub-agents#concurrent-subagent-limit) isn't enforced for the subagents Claude spawns with the Agent tool
* In auto permission mode, you aren't asked to [approve the first workflow launch](#approve-the-plan-before-it-runs)

`/effort ultracode` lasts for the current session; to have every session start with it, set the [`ultracode`](/docs/en/settings-reference#ultracode) setting. Turn it off with `/effort ultracode off` when you return to routine work. The `/effort` slider offers the toggle only [when ultracode is available](/docs/en/model-config#when-ultracode-is-available). Before v2.1.284, `/effort ultracode` set the session to `xhigh`, and `/effort ultracode off` failed with `Invalid argument`.

### Approve the plan before it runs

In the CLI, the prompt to approve a workflow run shows its planned phases and these options:

* **Yes, run it**: start the run
* **Yes, and don't ask again for `<name>` in `<path>`**: start, and skip this prompt for this workflow in this project from now on. Claude Code offers this option when you run a bundled, saved, or plugin workflow by name, not for a script Claude wrote for the current task.
* **View raw script**: read the script before deciding
* **No**: cancel

`Ctrl+G` opens the script in your editor. With **Yes, run it** or **No** selected, press `Tab` to [add a comment](/docs/en/permissions#add-a-comment-when-you-answer-a-permission-prompt) to your answer.

Whether you see this prompt depends on your [permission mode](/docs/en/permission-modes):

| Permission mode | When you're prompted |
| :- | :- |
| Auto | First launch only. Any **Yes** records consent in your user settings, and later launches start without prompting. Skipped entirely when ultracode is on |
| Manual, accept edits | Every run, unless you've selected **Yes, and don't ask again** for that workflow in this project |
| Bypass permissions | Claude Code doesn't prompt you. The run starts immediately |
| `claude -p`, Agent SDK | Claude Code doesn't prompt you |

In `claude -p` and the Agent SDK, the Workflow tool call goes through the same [permission evaluation](/docs/en/agent-sdk/permissions#how-permissions-are-evaluated) as the rest of the session. Deny rules, ask rules, and `dontAsk` mode apply to the call. To let the workflow start in these runs, use one of these:

* **Permission rule**: add `Workflow` to your allow rules to approve every workflow, or `Workflow(<name>)` to approve one saved workflow by name.
* **Auto permission mode**: run in [auto mode](/docs/en/permission-modes#eliminate-prompts-with-auto-mode), where the classifier reviews the call and can approve it.
* **Bypass permissions mode**: run in bypass permissions mode.
* **A hook**: return `"allow"` for the call from a [`PreToolUse`](/docs/en/hooks#pretooluse) hook. In [plan mode](/docs/en/permission-modes#analyze-before-you-edit-with-plan-mode), the workflow doesn't start on the hook's approval alone, so use a permission rule or your host's approval there instead.
* **Your host**: approve the call from the MCP tool you pass to the [`--permission-prompt-tool`](/docs/en/cli-reference#cli-flags) flag or from an Agent SDK [`canUseTool`](/docs/en/agent-sdk/user-input#handle-tool-approval-requests) callback.

In the Desktop app, you approve the run from a card that shows the workflow name. The progress view appears in the Background tasks side pane.

The subagents the workflow spawns use your [permission rules](/docs/en/settings-reference#permission-settings), and Claude Code picks their permission mode by the rules under [which permission mode a subagent runs in](/docs/en/sub-agents#permission-modes). To avoid prompts on a long run, add the tools the agents need to your allow rules before starting.

### Save the workflow for reuse

When Claude writes a workflow for a task you'll repeat, you can save that run's script as a command. A process like a review you run on every branch then runs the same orchestration each time.

Run `/workflows`, select the run you want to keep, and press `s`. In the save dialog, Tab toggles between the two save locations:

* `.claude/workflows/` in your project: shared with everyone who clones the repo
* `~/.claude/workflows/` in your home directory: available in every project, visible only to you. If you set [`CLAUDE_CONFIG_DIR`](/docs/en/env-vars), this location is the `workflows/` directory under that path.

The save dialog shows the resolved path for the personal location. Press Enter to save. The workflow runs as `/<name>` in future sessions from either location.

Claude Code checks the save location for symlinks before writing, and shows an error instead of writing through one:

* Project location: Claude Code refuses if `.claude`, `.claude/workflows`, or the target file is a symlink.
* Personal location: Claude Code refuses only if the target file itself is a symlink, so a `~/.claude` directory managed by a dotfiles tool still works.

In a monorepo with several `.claude/` directories, you can keep workflows alongside the package they apply to. Saving to the project location writes to the closest `.claude/workflows/` directory that already exists between your working directory and the repository root, or to the repository root if none exists yet. Project workflows also load from every `.claude/workflows/` along that path, and when more than one defines the same name Claude Code runs the one closest to the working directory.

If a project workflow and a personal workflow share a name, the project one runs.

### Distribute a workflow in a plugin

To share a workflow across teams or repositories, include it in a [plugin](/docs/en/plugins/overview). Place the script in a `workflows/` directory at the plugin root, or point to a different location with the [`workflows` manifest field](/docs/en/plugins/manifest-reference#fields).

Plugin workflows are namespaced by the plugin name. A plugin called `acme-tools` containing a script whose `meta.name` is `release-audit` runs as `/acme-tools:release-audit`.

### Pass input to a saved workflow

A saved workflow can accept input through the `args` parameter. The script reads it as a global named `args`. Use this to supply a research question, a list of target paths, or a configuration object at invocation time instead of editing the script for each run.

The following command runs a saved workflow with a JSON array of issue numbers, so the script can call array methods on the `args` global:

```text wrap theme={null}
/triage-issues [1024, 1025, 1030]
```

If `args` is omitted, the global is `undefined` inside the script.

## Example workflow prompts

A workflow fits best when the task is larger than one agent can hold in context, or when the same step needs to run across many items. The prompts below show common shapes. Each one asks Claude to write and run a workflow for that task; you don't write the script yourself.

### Audit many files for the same issue

Fan out one agent per file, then collect and verify the findings.

```text wrap theme={null}
use a workflow to audit every route handler under src/routes/ for missing authentication checks, and adversarially verify each finding before reporting it
```

### Keep fixing until a check passes

Run a checker, fix what failed, and repeat until it passes or stops making progress.

```text wrap theme={null}
use a workflow to run tsc --noEmit and keep fixing the reported errors until the type check passes or two rounds in a row make no progress
```

### Migrate many files in parallel

Discover the files to migrate, transform each one in an isolated copy so edits don't conflict, and verify each result.

```text wrap theme={null}
use a workflow to migrate every component under src/components/ from JavaScript to TypeScript, working on each file in its own isolated copy
```

### Review every changed file and write one summary

Run a reviewer per file, then pass all the findings to one agent that ranks and deduplicates them.

```text wrap theme={null}
use a workflow to review every file changed in this PR for correctness issues, then merge the per-file findings into one ranked summary
```

### Research a topic across many sources

Fan out readers across changelogs, issues, and docs, then synthesize. The bundled `/deep-research` workflow does this; you can also describe a narrower version.

```text wrap theme={null}
use a workflow to research how our three competitors handle rate limiting: read their public docs and recent changelog entries in parallel, then compare the approaches
```

### Find issues until the list stops growing

Keep searching in rounds and stop when new rounds turn up nothing new.

```text wrap theme={null}
use a workflow to find flaky tests in this repo: run the suite repeatedly, record which tests fail intermittently, and stop once two rounds in a row find nothing new
```

### What the saved script looks like

When you [save a workflow](#save-the-workflow-for-reuse), the file in `.claude/workflows/` holds a `meta` block followed by a script body that orchestrates subagents.

Here is the shape of a small one so you can recognize what Claude generated:

```javascript theme={null}
export const meta = {
  name: 'audit-routes',
  description: 'Audit every route handler for missing auth checks',
}

const found = await agent('List every .ts file under src/routes/.', {
  schema: { type: 'object', required: ['files'], properties: { files: { type: 'array', items: { type: 'string' } } } },
})

const audits = await pipeline(found.files, file =>
  agent(`Audit ${file} for missing authentication checks.`, { label: file }),
)

return audits.filter(Boolean)
```

The body is plain JavaScript with top-level `await`. `agent()` spawns one subagent, `pipeline()` runs one per item in a list, and `parallel()` runs a set of agent tasks at the same time and waits for all of them.

An `agent()` call resolves to `null` if you stop it mid-run or it hits an unrecoverable API error. `pipeline()` keeps each `null` in the results array, which is why the example ends with `.filter(Boolean)` to drop those entries, including the slot of [an agent that stalled on every attempt](#when-an-agent-stalls-and-restarts).

In [auto mode](/docs/en/permission-modes#eliminate-prompts-with-auto-mode), the prompt your script passes to `agent()` doesn't count as a request from you when the classifier reviews that subagent's actions, because Claude Code marks it as text the script computed.

If you pass a `schema` on an `agent()` call, that subagent returns JSON matching the shape instead of prose. Claude Code checks the schema before starting the subagent: when it can prove the schema contradicts itself, the call fails with an error naming the contradiction, and the subagent never starts. One contradiction it can prove is a `required` key that `additionalProperties: false` rules out.

> [!NOTE]
>
> For a subagent to start in auto mode from February 16, 2027, keep its schema within 4,096 characters, excluding descriptions. Over that, the call resolves to `null`.

If the subagent's output still fails validation after five attempts, the call fails with an error that includes the last validation failure. To change the attempt count, set [`MAX_STRUCTURED_OUTPUT_RETRIES`](/docs/en/env-vars).

### Edit a saved script

To change a [workflow you saved](#save-the-workflow-for-reuse), edit its `.js` file or ask Claude to make the change. Before you edit or ask, run the `/workflow-authoring` [bundled skill](/docs/en/skills#bundled-skills) to load the script-writing reference Claude works from. The skill requires Claude Code v2.1.248 or later.

To run the edited version in the current session, run [`/reload-skills`](/docs/en/commands#all-commands) to re-read the workflow directories, then run `/<name>` again.

Claude Code applies these rules to each part of the file when it loads and runs the script:

* **`meta` block**: keep `export const meta` as the first statement, and keep it a plain object literal with a `name` and a `description`. If it contains anything other than literal values, such as a variable, a function call, or a spread, Claude Code drops `/<name>` from `/` autocomplete.
* **Body**: besides `agent()`, `pipeline()`, and `parallel()`, you can call `phase()` to group the agents that follow under a title in the progress view, call `log()` to show a message above the phases, and read the [`args`](#pass-input-to-a-saved-workflow) global. If the body has a syntax error, Claude Code reports it when you run the workflow.
* **`phases`**: if you list them in `meta`, give each entry exactly the title you pass to `phase()`. A `phase()` title with no entry gets a progress group of its own.
* **Timestamps and randomness**: Claude Code makes `Date.now()`, `Math.random()`, and a no-argument `new Date()` throw inside the script, so that a [relaunched run](#resume-after-a-pause) repeats the same `agent()` calls. Pass a timestamp in through `args` instead.

You can also edit [the script of a single run](#how-a-workflow-runs). [Resume a run](#resume-after-a-pause) covers which agents run again when you relaunch an edited script. For the Workflow tool's inputs, see its entry in the [Agent SDK reference](/docs/en/agent-sdk/typescript#workflow).

## How a workflow runs

The workflow runtime executes the script in an isolated environment, separate from your conversation. Intermediate results stay in script variables instead of landing in Claude's context.

Unless Claude starts a run from a script file's path, Claude Code writes the run's script to a file under your session's directory in `~/.claude/projects/`. Claude receives the script's path when the run starts, so you can ask for it. You can open that file to read the orchestration Claude wrote, diff it against a previous run's script, or edit it and ask Claude to relaunch from the edited version.

Claude can start a workflow only from a script file the session is already allowed to read. To run a script kept outside your working directory, add its directory with [`/add-dir`](/docs/en/permissions#working-directories) or a [Read allow rule](/docs/en/permissions#read-and-edit) first.

The runtime tracks each agent's result as the run progresses, which is what makes a run [resumable](#resume-after-a-pause) within the same session.

### Prompt caching in a fan-out

Agents in the same run can read each other's [prompt cache](/docs/en/prompt-caching#subagents-and-the-cache). Two agents that run with the same model, effort level, agent type, tools, output schema, and working directory build the same tools-and-system-prompt prefix, so an agent that starts after a matching sibling's response has begun reads that sibling's cache on its first request.

A workflow agent's requests fall outside the main conversation's [cache TTL bucket](/docs/en/prompt-caching#which-ttl-each-request-gets), so its cache holds for five minutes by default, including on a Claude subscription. To keep it for an hour, set [`subagentPromptCacheTtl`](/docs/en/settings-reference#subagentpromptcachettl) to `1h`. The API bills 1-hour cache writes at a higher rate.

When a fan-out starts several matching agents at once, Claude Code holds all but the first until the first agent's response begins, then releases the held agents together so their first requests read the shared prefix instead of each processing it uncached. Claude Code caps the hold at [`CLAUDE_CODE_WORKFLOW_PREFIX_STAGGER_MS`](/docs/en/env-vars) milliseconds, `5000` by default. Set it to `0` to disable the hold.

### Behavior and limits

The workflow runtime applies the following constraints:

| Constraint | Why |
| :- | :- |
| No mid-run user input | A run pauses on its own only for agent permission prompts and a [usage-limit wait](#when-a-run-hits-your-usage-limit). For sign-off between stages, run each stage as its own workflow |
| No direct filesystem or shell access from the workflow itself | Agents read, write, and run commands. The script coordinates the agents |
| No module loading: a script that contains `import()` fails before the run starts | The script body is plain JavaScript. Put work that needs a library in an agent's task |
| Up to 16 concurrent agents by default, fewer when Claude Code has fewer CPUs available, including inside a CPU-limited container. To change the limit, set [`CLAUDE_CODE_WORKFLOW_MAX_CONCURRENT_AGENTS`](/docs/en/env-vars#variables) to a value from 1 to 256, which requires Claude Code v2.1.269 or later | Bounds local resource use |
| In a fan-out, agents that share the first agent's prompt-cache prefix start up to 5 seconds after it by default | All but the first read the [prefix the first agent cached](#prompt-caching-in-a-fan-out) instead of each processing it uncached |
| Up to 4,096 items in a single `parallel()` or `pipeline()` call: the runtime rejects a longer list with an error | A silent cap would drop part of the workload without telling the script |
| 1,000 `agent()` calls per run | Prevents runaway loops |

## Manage runs

Once a run starts, you manage it from the `/workflows` view, or by expanding its progress line in the task panel below the input box.

When you stop a run, it stays in the task panel while any of its agents' processes are still running. If you stop it again, Claude Code re-signals those processes.

### Resume a run

To resume a paused, stopped, or failed run, open it in [`/workflows`](#watch-the-run) and press `p`. If the progress view's footer doesn't list `p`, ask Claude to relaunch the workflow with the same script. Claude Code refuses to resume a run until its agents have exited. Agents that finished usually [return their saved results](#which-agents-run-again).

#### Which agents run again

Claude Code replays the run in the order agents start, and each agent either returns its saved result or runs again:

* **Completed**: returns its saved result. The first agent whose prompt differs from the previous run, because you edited the script or an earlier agent returned something different, runs again, and so does every agent after it, even ones that completed.

  Before v2.1.305, completed agents could also run again when you relaunched an unedited script whose `pipeline()` items or `parallel()` tasks ran more than one agent each. To stop those reruns for new runs, update Claude Code.
* **Still running when you stopped**: starts over. Stopping the whole run doesn't count any agent as failed.
* **Failed**, including [at a usage limit](#when-a-run-hits-your-usage-limit): runs again, and completed agents that started after it failed can run again too. Stopping one agent alone, by selecting it in [`/workflows`](#watch-the-run) and pressing `x`, counts as failing.

If you edit a script that started A, B, C, and D so that it starts A, C, B, and D, the second agent to start is now C, where the previous run started B. Relaunching returns A from cache and runs C, B, and D again.

#### Resume after you leave the session

If you background your session or exit Claude Code while a workflow run is in progress, the run doesn't continue on its own. The run continues only when Claude relaunches it with a `Workflow` call, which [replays the run from its saved results](#which-agents-run-again).

* **You backgrounded the session or chose [`Move to background and exit`](/docs/en/agent-view#from-inside-a-session)**: if the run hasn't continued when you check the [background session](/docs/en/agent-view#what-carries-over-when-you-background), ask Claude there to relaunch the workflow. Depending on your [permission mode](#approve-the-plan-before-it-runs), Claude Code asks you to approve the relaunch first. If the session shows under `Needs input` in agent view, [attach to it](/docs/en/agent-view#attach-to-a-session) to answer the approval prompt.
* **The relaunch in the background session failed with `nothing to resume`**: ask Claude to start the workflow over as a new run. If Claude started the run from the path of a script file outside `~/.claude/projects/`, such as one in your working directory, Claude can't relaunch it in the background session.
* **You chose `Exit and stop tasks`, or weren't offered `Move to background and exit`**: the run stopped with the session, and Claude Code keeps the run's saved results under that session's directory in `~/.claude/projects/`. Resume the session with `claude --resume` in your shell, then ask Claude to relaunch the workflow. In a fresh session, Claude has no earlier run to relaunch and starts the workflow over.

In a [cloud session](/docs/en/claude-code-on-the-web), Claude Code also saves the run's results with the session's conversation history, which survives when the session's VM is reclaimed. When you [reopen such a session](/docs/en/claude-code-on-the-web#environment-expired) and ask Claude to relaunch the workflow, completed agents still return their saved results.

In local and cloud sessions alike, when Claude relaunches an earlier run and Claude Code can't find that run's saved results at all, the relaunch fails with a `nothing to resume` error instead of starting the run over on its own. Ask Claude to start the workflow over as a new run.

### When a run hits your usage limit

When an agent hits your claude.ai [usage limit](/docs/en/interactive-mode#wait-for-a-usage-limit-to-reset), the run pauses rather than failing that agent. The agents that hit the limit wait for the reset, and no new agents start. Shortly after the limit resets, the waiting agents run again and the run continues on its own. Requires Claude Code v2.1.271 or later, or [v2.1.319 or later](/docs/en/desktop#claude-code-version-in-the-code-tab) in the Desktop [Code tab](/docs/en/desktop). On earlier versions, the affected agents fail.

While the run waits, its progress line in the task panel and the [`/workflows`](#watch-the-run) header show when the limit resets. In the Code tab, you see `Paused at usage limit`. Keep the app open so the run can continue.

The run pauses only when all of these hold; when one doesn't, the affected agent fails instead:

* The session is signed in with a claude.ai subscription without [usage-based billing](/docs/en/interactive-mode#start-a-wait-yourself), and is one of these session types:
  * An interactive terminal session. A run doesn't pause in [non-interactive mode](/docs/en/headless) with `claude -p` or the [Agent SDK](/docs/en/agent-sdk/overview), in a [background session](/docs/en/agent-view), or in a [Remote Control](/docs/en/remote-control) or [agent team](/docs/en/agent-teams) teammate session.
  * A local session you started in the Code tab. A run doesn't pause in an SSH, WSL, or [scheduled task](/docs/en/desktop-scheduled-tasks) session, in one started from Remote Control or through a [corporate launcher](/docs/en/corporate-launcher), or while [`CLAUDE_CODE_DISABLE_NONESSENTIAL_TRAFFIC`](/docs/en/env-vars#variables) is set.
* [`autoContinueAtUsageLimit`](/docs/en/settings-reference#autocontinueatusagelimit) is on, the same setting that lets the session itself [wait for a usage limit to reset](/docs/en/interactive-mode#wait-for-a-usage-limit-to-reset). If you turn it off during a wait, the wait ends and the waiting agents fail.
* In the Code tab, the **Auto-continue when limits reset** checkbox on a [session-limit card](/docs/en/errors#youve-hit-your-session-limit) is checked, as it is by default. If you uncheck it, runs in your Code tab sessions stop pausing, unless managed settings set `autoContinueAtUsageLimit` to `true`.
* The limit resets within 24 hours. A weekly limit can reset further out.
* The run hasn't already waited twice. When it hits the limit a third time, the agent fails.

To finish a run whose agents failed at the limit, ask Claude to [relaunch the workflow](#which-agents-run-again) after the limit resets.

### When an agent stalls and restarts

An agent whose output stops arriving for long enough starts over from the same prompt. In [`/workflows`](#watch-the-run), its name gains a `(retry 1)` suffix and its detail shows `attempt 2 (stalled)`. The restart is automatic, so you don't need to do anything.

Files the stalled attempt already changed stay changed. The stall window is how long Claude Code waits for output from an agent before it ends the attempt. Time the agent spends waiting on its own tool calls or on a [usage-limit reset](#when-a-run-hits-your-usage-limit) doesn't count toward the stall window.

An agent restarts at most five times, counting any restart you ask for with `r`. If the sixth attempt stalls as well, the `agent()` call fails, and the start of the error says why:

* `agent stalled on all 6 attempts`: every attempt went the whole window without output. If the agent's work keeps it silent that long, lengthen the window
* `agent lost its reply on all 6 attempts`: every attempt's response stream went silent and Claude Code gave up waiting on it. Lengthening the stall window doesn't help, since a [streaming idle watchdog](/docs/en/network-config#streaming-idle-watchdogs) ended the response first and `CLAUDE_STREAM_IDLE_TIMEOUT_MS` sets that watchdog's timeout
* `agent abandoned after 6 attempts`: the attempts ended in different ways, which the error lists in order

You can give one agent or every agent more time to produce output before the window ends:

* **One agent**: pass `stallMs` in milliseconds on its `agent()` call, such as `agent(prompt, { stallMs: 1800000 })` for 30 minutes
* **Every agent**: set [`CLAUDE_ASYNC_AGENT_STALL_TIMEOUT_MS`](/docs/en/env-vars#variables), which also applies to subagents outside workflows

Whether the run continues after the failure depends on how your script called the agent:

* **Inside [`parallel()` or `pipeline()`](#what-the-saved-script-looks-like)**: the run carries on with `null` in place of the agent's result
* **Awaited directly**: the run ends with the error

To try again, ask Claude to relaunch the workflow. [Resume a run](#resume-after-a-pause) covers what runs again.

### Cost

A workflow spawns many agents, so a single run can use meaningfully more tokens than working through the same task in conversation. Runs count toward your plan's usage and rate limits.

To gauge the spend before committing to a large task, run the workflow on a small slice first, such as one directory or a narrow question. You can stop the run in the `/workflows` view at any time and usually [keep completed work](#resume-after-a-pause). To keep runs to fewer agents, choose the `small` [size guideline](#set-a-size-guideline).

Claude Code also flags a run that grows unusually large. When a workflow schedules more than 25 agents, or its projected token total passes 1.5 million, its progress line in the task panel below the input box shows a `Large workflow` warning. The warning points you to [`/workflows`](#watch-the-run), where you can stop the run.

The warning is advisory: it doesn't pause or limit the run. Two settings change when you see it:

* If you choose a [size guideline](#set-a-size-guideline) yourself, its agent count replaces the 25-agent threshold. The built-in default guideline leaves the threshold at 25.
* Sessions with [ultracode](#let-claude-decide-with-ultracode) on don't show the warning, because turning ultracode on already opts you in to large runs.

Claude Code picks each workflow agent's model in the same [order it uses for subagents](/docs/en/sub-agents#choose-a-model). A model the script names for a stage counts as the per-invocation model in that order. When nothing else assigns one, the agent runs on your session's model.

You can control the model cost in the following ways:

* Check `/model` before a large run if you usually switch to a smaller model for routine work
* Ask Claude to use a smaller model for stages that don't need the strongest one when you describe the task

When an [`availableModels` allowlist](/docs/en/model-config#restrict-model-selection) blocks a model the script requests for an agent, that agent runs on a substituted model instead, following the same [substitution rules as subagents](/docs/en/sub-agents#when-an-allowlist-blocks-a-subagent-model).

### Set a size guideline

A size guideline tells Claude how many agents to aim for when it writes a dynamic workflow. Claude Code sends the guideline to Claude as advice, not a cap, so a prompt that calls for a different scale still overrides it.

Each value maps to an agent count:

| Value | Agent count Claude aims for |
| :- | :- |
| `unrestricted` | No guideline: Claude sizes the workflow to the task |
| `small` | Fewer than 5 agents |
| `medium` | Fewer than 10 agents |
| `large` | Fewer than 50 agents |

The default is `medium`, or `small` when you're signed in on a Pro plan with Claude Code v2.1.271 or later. Until you choose a value, the `/config` row marks the value as the default, and the workflow's `Running in background` line names the size in force.

To change the guideline, pick a value for the Dynamic workflow size setting in `/config`, or run `/config workflowSizeGuideline=small`. You can also set the [`workflowSizeGuideline` key](/docs/en/settings-reference#workflowsizeguideline) in any settings file; that value takes precedence over `/config`, and Claude Code hides the `/config` row while a settings file provides one.

Changes take effect on the next prompt. The [runtime agent caps](#behavior-and-limits) still apply regardless of the setting.

### Turn workflows off

Workflows are available in the CLI, the Desktop app, the IDE extensions, [non-interactive mode](/docs/en/headless) with `claude -p`, and the [Agent SDK](/docs/en/agent-sdk/overview). The same disable settings apply on every surface.

You can turn workflows off for yourself in `/config`, in your settings, or with an environment variable:

* Toggle Dynamic workflows off in `/config`. Persists across sessions.
* Set `"disableWorkflows": true` in `~/.claude/settings.json`. Persists across sessions.
* Set `CLAUDE_CODE_DISABLE_WORKFLOWS=1`. Read at startup, so it applies wherever you set it.

To turn workflows off for your whole organization, set `"disableWorkflows": true` in [managed settings](/docs/en/managed-settings), or use the toggle on the [Claude Code admin settings](https://claude.ai/admin-settings/claude-code) page.

If you use only the admin settings toggle or [server-managed settings](/docs/en/server-managed-settings), workflows can still run when `ANTHROPIC_BASE_URL` points at an LLM gateway. For the settings to deploy, see [Keep dynamic workflows off in gateway sessions](/docs/en/llm-gateway#keep-dynamic-workflows-off-in-gateway-sessions).

When workflows are disabled:

* The `/workflows` progress view, the workflow commands, and the `/workflow-authoring` skill are unavailable
* The `ultracode` keyword no longer triggers a run, and the **Ultracode** toggle is removed from `/effort`

A run that was already in progress keeps going.

Turning workflows off also makes [ultracode](#let-claude-decide-with-ultracode) unavailable. No managed setting rules out ultracode alone: wherever it's [available](/docs/en/model-config#when-ultracode-is-available), users can turn it on with `/effort ultracode`. An [effort cap](/docs/en/model-config#organization-effort-limits) lowers the effort level a session with ultracode on runs at, but doesn't turn ultracode off.

## Related resources

* [Run agents in parallel](/docs/en/agents): compare subagents, agent view, agent teams, and workflows
* [Create custom subagents](/docs/en/sub-agents): the worker primitive workflows orchestrate
* [Manage costs](/docs/en/costs): how multi-agent runs count toward usage limits