# Run parallel sessions with worktrees
Source: https://code.claude.com/docs/en/worktrees

Isolate parallel Claude Code sessions in separate git worktrees so changes don't collide. Covers the `--worktree` flag, subagent isolation, `.worktreeinclude`, cleanup, and non-git VCS hooks.

A [git worktree](https://git-scm.com/docs/git-worktree) is a separate working directory with its own files and branch, sharing the same repository history and remote as your main checkout. Running each Claude Code session in its own worktree gives it a separate copy of the files to edit, so one session can build a feature while a second fixes a bug.

> [!NOTE]
>
> If you use another version control system or the desktop app, follow the instructions for your setup:
>
> * **Other version control systems**: [configure hooks to replace the git logic](#non-git-version-control)
> * **Desktop app**: see [Run a session in its own worktree](/docs/en/desktop#run-a-session-in-its-own-worktree)

Worktrees are one of several ways to run Claude in parallel. They isolate file edits. [Subagents](/docs/en/sub-agents) split work up inside one session, and [cross-session messaging](/docs/en/cross-session-messaging) lets Claude pass findings between the sessions in your worktrees. See [Run agents in parallel](/docs/en/agents) to compare the approaches, or skip ahead to [Isolate subagents with worktrees](#isolate-subagents-with-worktrees) to use worktrees and subagents together.

Most sessions need only the first two sections: [start Claude in a worktree](#start-claude-in-a-worktree), then [clean up when you exit](#clean-up-worktrees). Return to the rest of the page when you need to [resume a session](#resume-a-worktree-session), [change how worktrees are created](#customize-worktree-creation), or [debug a failure](#troubleshooting).

## Start Claude in a worktree

Pass `--worktree` or `-w` with a name to create a worktree and start Claude in it. By default, the worktree is created under `.claude/worktrees/<name>/` at your repository root, on a new branch named `worktree-<name>`:

```bash theme={null}
claude --worktree feature-auth
```

Run the command again with a different name in another terminal to start a second isolated session. If you omit the name, Claude generates one such as `bright-running-fox`.

Before you start an interactive session with `--worktree` in a directory you haven't trusted, run `claude` there once and accept the [trust dialog](/docs/en/permissions#project-allow-rules-and-workspace-trust). Without that trust, Claude Code exits with an error. You can skip this step for `claude -p --worktree`, unless you also pass `--restricted`.

> [!TIP]
>
> Add `.claude/worktrees/` to your `.gitignore` so worktree contents don't appear as untracked files in your main checkout.

### Set up the worktree environment

A worktree is a fresh checkout, so initialize your development environment there: ask Claude to install dependencies, or run your project's setup yourself in the worktree directory under `.claude/worktrees/`. To carry gitignored files such as `.env` into every new worktree automatically, add a [`.worktreeinclude` file](#copy-gitignored-files-into-worktrees).

### Ask Claude to create a worktree

You can also ask Claude to "work in a worktree" during a session, and it creates one with the [`EnterWorktree`](/docs/en/tools-reference#enterworktree-tool-behavior) tool. Once in a worktree, Claude can switch directly to another one under `.claude/worktrees/` by calling `EnterWorktree` with the target path; the previous worktree stays on disk untouched.

When Claude enters a path outside the repository's `.claude/worktrees/` directory, Claude Code asks for your approval first. The move takes the session's working directory, write access, and project configuration such as `CLAUDE.md` and settings to that location. An `EnterWorktree` [permission rule](/docs/en/permissions) or choosing "don't ask again" doesn't suppress this prompt; only `bypassPermissions` mode skips it.

> [!NOTE]
>
> **Hook paths don't follow the worktree.** After Claude enters a worktree, Claude Code keeps `${CLAUDE_PROJECT_DIR}` in your [hooks](/docs/en/hooks#reference-scripts-by-path) where it was and passes the worktree path to them a different way:
>
> * **`${CLAUDE_PROJECT_DIR}` remains the same**: it still points at the directory the session started in, so a hook command such as `${CLAUDE_PROJECT_DIR}/.claude/hooks/check-style.sh` still runs the script there.
> * **`cwd` follows Claude**: the `cwd` field in the hook's [input JSON](/docs/en/hooks#common-input-fields) is the worktree root, and it moves again when Claude runs `cd`. Read it when a hook needs the worktree path.

#### Claude has no `EnterWorktree` tool

If you ask Claude to work in a worktree and it has no `EnterWorktree` or `ExitWorktree` tool, check whether [`permissions.blockWritesOutsideWorkingDirectories`](/docs/en/settings-reference#permissions-blockwritesoutsideworkingdirectories) is on. Once the key is on, Claude Code removes both worktree tools or refuses calls to them.

You can keep working in worktrees while the key is on:

* **Interactive sessions**: start the session in a worktree with `claude --worktree`.
* **[Background sessions](/docs/en/agent-view#how-file-edits-are-isolated)**: Claude Code refuses a background session's edits in your main checkout until the session calls `EnterWorktree`, which it doesn't have. Any of these lets the session edit:
  * Start it with `claude --bg --worktree`
  * Set [`worktree.bgIsolation`](/docs/en/settings-reference#worktree-bgisolation) to `"none"`
  * Have Claude edit in a worktree made with `git worktree add` under the directory the session started in

To get the tools back, run `/status` in the session to list the [setting sources it loaded](/docs/en/settings#check-what-loaded), and remove the key from every file that sets it. Then restart Claude Code. If managed settings set the key, ask your administrator whether the policy should change.

## Clean up worktrees

When you exit an interactive session in a worktree Claude created with git, Claude checks for work: changed or untracked files, uncommitted work inside checked-out submodules, and new commits. Your gitignored files, such as `.env`, don't count, so you can lose them at exit. Copy out files you need before exiting. For a worktree your [WorktreeCreate hook](/docs/en/hooks#worktreecreate) created, see [WorktreeRemove](/docs/en/hooks#worktreeremove).

* **Claude Code finds another session in the worktree**: the worktree and branch stay even if you choose removal. Follow the `Worktree kept at` message
* **The worktree is clean**:
  * If you [named](/docs/en/sessions#name-your-sessions) the session, or [resumed it](#resume-a-worktree-session) in an existing worktree on v2.1.359 or later, Claude asks before removing the worktree
  * Otherwise, Claude removes it and its branch automatically
* **The worktree has work in it**: Claude prompts you to keep or remove the worktree. Keeping preserves the directory and branch so you can [return later](#resume-a-worktree-session). Removing deletes the worktree directory and its branch, along with all the work in them
* **Another branch is checked out**: if the worktree is on a branch other than its own that has commits past the worktree's starting commit, Claude prompts you to keep or remove the worktree. Either answer keeps that other branch and its commits. Removing deletes the worktree directory and the worktree's own branch, the one Claude created with it
* **The worktree's state can't be verified**: when Claude Code can't count the worktree's changes or can't inspect its submodule checkouts, it prompts you rather than removing the worktree automatically. The prompt names what it couldn't check

The worktree stays on disk after you exit these sessions:

* A session you start with `--worktree --tmux`
* A non-interactive run with `-p`

To remove the worktree, run `git worktree remove <path>`. If git refuses because the worktree is locked, run `git worktree unlock <path>` first.

On Windows, update to Git for Windows 2.54 or later before you run `git worktree remove` on a worktree that contains an NTFS junction. Older versions can also delete the files in the folder that the junction points to.

## Resume a worktree session

To return to a worktree you kept, run `claude --worktree <name> --resume <session-id>` from the main checkout, using the session ID printed on exit. For `<name>`, type the folder name under `.claude/worktrees/` with `/` in place of any `+`.

### Resume without `--worktree`

When you resume a session that ended [isolated](#how-claude-code-enforces-isolation) in its worktree and that you didn't [exit](#clean-up-worktrees), Claude Code returns the session to that worktree and keeps it isolated. This holds for interactive resumes, for `--continue` and `--resume` in [non-interactive mode](/docs/en/headless) with `-p`, and for the Agent SDK. Back inside the worktree, Claude can leave with the [`ExitWorktree`](/docs/en/tools-reference) tool [when the session has that tool](#claude-has-no-enterworktree-tool).

Before returning the session to its worktree, Claude Code verifies that the worktree is still a checkout separate from the main one, and declines to re-enter a worktree that fails the check. For a git worktree, the check reads its git metadata. A worktree without git metadata, such as one a [`WorktreeCreate` hook](#non-git-version-control) created, can pass the check; the cases Claude Code still refuses are listed with their recoveries under [Claude Code refuses to use a worktree](#claude-code-refuses-to-use-a-worktree). For the messages and how to recover from each, see [The session resumes outside its worktree](#the-session-resumes-outside-its-worktree).

#### Which worktree Claude Code re-enters when you resume

Where you launch from, and how you resume, change what Claude Code re-enters:

* **Launch directory**: resume with `--resume` from the main checkout or another directory of the repository. Claude Code re-enters a worktree it created with git under `.claude/worktrees/` even when you launch from inside it. When you launch from inside any other worktree, Claude Code re-enters it only if it can vouch for it from there: a worktree that is its own repository, one without git metadata, or a launch from a subdirectory of a worktree you created with `git worktree add` declines, so launch those from the main checkout.
* **`--continue`**: Claude Code picks the most recent session recorded under the directory you start from. On v2.1.359 or later, in interactive mode it can also pick a more recent session that started in that directory and crashed in a worktree under `.claude/worktrees/`.
* **`--fork-session`**: the forked session starts in the directory you launched Claude from, and Claude Code leaves the original session's worktree untouched.
* **Deleted worktree**: if the worktree directory no longer exists, Claude Code resumes the session in the directory you launched Claude from. It tells you the worktree is gone and clears the session's worktree binding.

> [!NOTE]
>
> Before v2.1.212, a non-interactive resume stayed in the starting directory and `ExitWorktree` reported that there was no active worktree session to exit.

### Resume a worktree session in VS Code

To resume a worktree session in the VS Code extension, [reopen the conversation](/docs/en/vs-code-guide#resume-past-conversations). When you reopen it, or the extension [reopens it after a window reload](/docs/en/vs-code-guide#continue-conversations-after-a-reload), it resumes in the worktree if Claude Code created the worktree under `.claude/worktrees/` and it still exists. To open the worktree in a new VS Code window, click the **Open** or **Open worktree** button on the worktree banner in the chat panel.

### Transcript location

When Claude enters or exits a worktree that Claude Code created with git, the transcript follows. Claude Code records the session under the session's new working directory, the same way [`/cd`](/docs/en/permissions#move-the-session-to-another-directory) does, so `/desktop` and `--resume` find it there. Exiting moves it back the same way.

## How Claude Code enforces isolation

While a session is isolated in a worktree, Claude Code blocks the tool calls the checks below define. A session becomes isolated when you start it with `--worktree` but not `--tmux`, or Claude moves it with `EnterWorktree`.

The same enforcement covers every subagent Claude spawns from the isolated session. It applies whether the session is interactive or started in the [background](/docs/en/agent-view#how-file-edits-are-isolated). [Subagents that run in their own worktree](#isolate-subagents-with-worktrees) carry the same checks.

Claude Code applies these checks:

* **File edits**: Claude Code blocks an `Edit`, `Write`, or `NotebookEdit` that targets a path in the main checkout. To change a file in the main checkout, edit it yourself or start an interactive session there.
* **Command working directory**: Claude Code blocks a Bash, PowerShell, or Monitor command whose working directory resolves to the main checkout, or whose working directory it can't verify stays outside it.
* **Git redirects**: Claude Code blocks a Bash or Monitor command when it can tell from the command's text that the command redirects git into the main checkout. The redirect can come through `git -C`, `--git-dir`, a `GIT_DIR` or `GIT_WORK_TREE` variable, or a `cd` into the main checkout before running git.

A command can still reach the main checkout in ways such as these:

* **Without git**: the command writes files there, such as with `cp` or a shell redirect
* **With git, when Claude Code can't tell from the text where git runs**: for example, inside a script, or when the command works out the path as it runs

Your [permissions](/docs/en/permissions) and [sandboxing](/docs/en/sandboxing) settings still apply to those commands.

The checks apply to the repository you launched Claude Code from. They also cover the main checkout a linked worktree is linked from. For PowerShell commands, Claude Code applies only the working-directory check.

Claude sees each refusal as a tool error that names the worktree and says how to proceed. For a refused command, see [what the refusal message means and how to clear it](/docs/en/errors#command-blocked-by-the-worktree-isolation-checks).

## Isolate subagents with worktrees

Subagents can run in their own worktrees so parallel edits don't conflict. Ask Claude to "use worktrees for your agents", or add `isolation: worktree` to the frontmatter of a [custom subagent](/docs/en/sub-agents#supported-frontmatter-fields).

This subagent in `.claude/agents/` sets the field:

```markdown theme={null}
---
name: refactorer
description: Applies mechanical refactors across many files
isolation: worktree
---

Apply the requested refactor across every affected file, then run the tests
and report the results.
```

If your [WorktreeCreate hook](/docs/en/hooks#worktreecreate) created the subagent's worktree, see [WorktreeRemove](/docs/en/hooks#worktreeremove). Otherwise, Claude Code checks the worktree with git when the subagent finishes:

* **Changed files, untracked files, or new commits**: the worktree stays until it qualifies for the [periodic sweep](#clean-up-subagent-and-background-session-worktrees).
* **A clean `git status` and no new commits**: Claude Code can remove the worktree right away.

Subagent worktrees use the same [base branch](#choose-the-base-branch) as `--worktree`, so they branch from your repository's default branch unless `worktree.baseRef` is set to `"head"`.

A subagent in its own worktree takes the instruction files it [starts with](/docs/en/sub-agents#what-loads-at-startup) from your main conversation, not from its worktree. When that worktree is in the default location under `.claude/worktrees/`, the subagent also doesn't load the `CLAUDE.md` file or `.claude/rules/` directory at the worktree's root as it reads files there, even if those differ on the worktree's branch.

### Clean up subagent and background-session worktrees

Claude Code runs a periodic sweep that removes worktrees that Claude created for subagents and [background sessions](/docs/en/agent-view#how-file-edits-are-isolated) once they are older than your [`cleanupPeriodDays`](/docs/en/settings-reference#cleanupperioddays) setting, following the [retention sweep rules](/docs/en/claude-directory#cleaned-up-automatically).

When you [background](/docs/en/agent-view#send-the-session-to-the-background) a `--worktree` session, its worktree becomes a background-session worktree that the sweep can remove. The sweep leaves a worktree in place in cases such as these:

* The worktree still holds work: changed or untracked files, or unpushed commits. Your gitignored files don't count, so copy out any you need.
* A checked-out submodule in the worktree holds changed or untracked files, or Claude Code can't inspect the worktree's submodules. This check requires Claude Code v2.1.274 or later.
* One of the [git config errors that block worktree creation](#git-lfs-content-is-missing-from-a-worktree-claude-code-created) applies.
* You created the worktree with `git worktree add` outside `.claude/worktrees/`.

#### Worktree locks and manual removal

Claude Code takes a `git worktree lock` on the worktree it creates for an agent, so that concurrent cleanup can't remove it during the agent's first run, before any [resume](/docs/en/sub-agents#resume-subagents). The worktree Claude Code created for a backgrounded session has the same lock while the session runs, so the sweep keeps the worktree and `git worktree remove` refuses it.

The sweep also releases a lock Claude Code set for a session whose process has exited, so a killed background session doesn't leave its worktree permanently locked. The sweep never releases a lock you set yourself with `git worktree lock`.

To clean up a worktree that the sweep keeps, run `git worktree remove`, adding `--force` if the worktree has uncommitted changes or untracked files. If git refuses because the worktree is locked, run `git worktree unlock` on it first.

## Customize worktree creation

Claude Code's defaults for creating worktrees cover most sessions: it creates them under `.claude/worktrees/`, branches them from your repository's default branch, and checks out only tracked files. The options in this section change those defaults.

### Choose the base branch

New worktrees branch from the repository's default branch. Set `worktree.baseRef` in [settings](/docs/en/settings-reference#worktree-baseref) to branch from your local `HEAD` instead. The setting accepts two values:

* `"fresh"` (default): branch from the repository's default branch on the remote, usually `main`, so the worktree starts from a clean tree matching the remote.
* `"head"`: branch from your current local `HEAD`, so the worktree carries your unpushed commits. Inside a worktree, `"head"` resolves to that worktree's `HEAD`.

You can't set `worktree.baseRef` to a branch name. To start a worktree from a specific existing branch, [create it with git directly](#manage-worktrees-manually).

For a `"fresh"` base, Claude Code keeps `origin/HEAD` current:

* When the repository hasn't been fetched in the last 24 hours, Claude Code fetches the default branch. If the fetch fails or times out, the worktree starts from the locally cached ref.
* The fetch never waits for input in your terminal. It also counts as failed when git or ssh would ask for a password, a key passphrase, or confirmation of a new SSH host.
* If no remote is configured, or `origin/HEAD` isn't cached locally and can't be fetched, the worktree falls back to your current local `HEAD`.

This example sets new worktrees to branch from your local `HEAD`:

```json theme={null}
{
  "worktree": {
    "baseRef": "head"
  }
}
```

### Branch from a pull request

To branch from a specific pull request or merge request, pass `--worktree` the number prefixed with `#`, a GitHub pull request URL, or a GitLab merge request URL such as `https://gitlab.com/group/repo/-/merge_requests/123`. Claude Code fetches that change's head commit from `origin` and creates the worktree at `.claude/worktrees/pr-<number>`. Quote the argument so your shell doesn't treat `#` as the start of a comment:

```bash theme={null}
claude --worktree "#1234"
```

Claude Code ignores the host and repository in a URL you pass, and picks the fetch path by `origin`'s host:

* **github.com**: fetches `pull/<number>/head`
* **gitlab.com**: fetches `merge-requests/<number>/head`
* **GitHub Enterprise, self-managed GitLab, or any other host**: uses `pull/` for a pull request URL, `merge-requests/` for a merge request URL, and whichever exists for a `#` number. If both exist at different commits, follow the `Cannot use PR/MR #<number>` message.

This fetch never waits for input in your terminal. If git or ssh would ask for a password, a key passphrase, or confirmation of a new SSH host, the fetch fails instead and Claude Code exits with an `Error creating worktree: Failed to fetch PR/MR #<number>` message. A key that `ssh-agent` holds still works, so load your key there and run `git fetch` once by hand to record a new host before you start.

### Copy gitignored files into worktrees

A worktree is a fresh checkout, so untracked files like `.env` or `.env.local` from your main repository are not present. To copy them automatically when Claude creates a worktree, add a `.worktreeinclude` file to your project root.

The file uses `.gitignore` syntax. Only files that match a pattern and are also gitignored are copied, so tracked files are never duplicated.

If you write a pattern that starts with `**/` and the files you want are inside a directory that is gitignored as a whole, Claude Code copies them only when that directory itself matches the pattern, or when the first name after the `**/` is one of the names in the directory's path. For example, if you write `**/.claude/skills/*.md`, that first name is `.claude`, so Claude Code copies the matching files out of an ignored `.claude/` directory. To copy files out of an ignored directory that a `**/` pattern doesn't reach, name the directory in the pattern instead: write `vendor/**/config.json` rather than `**/config.json`. Before v2.1.239, Claude Code copied files out of a wholly ignored directory for a `**/` pattern only when the directory itself matched the pattern.

This `.worktreeinclude` copies two env files and a secrets config into each new worktree:

```text .worktreeinclude theme={null}
.env
.env.local
config/secrets.json
```

This applies to every worktree Claude Code creates with git: `--worktree` worktrees, [subagent worktrees](#isolate-subagents-with-worktrees), and parallel sessions in the [desktop app](/docs/en/desktop#work-in-parallel-with-sessions). With a [`WorktreeCreate` hook](#non-git-version-control), copy the files inside the hook script.

### Reuse a worktree name

If a worktree with the name you pass to `--worktree` already exists, Claude Code opens it instead of creating a new one. If Claude Code stops with an error containing `belongs to a different repository` or `is a leftover worktree`, see [The worktree directory `belongs to a different repository`](#belongs-to-a-different-repository).

> [!WARNING]
>
> If you remove a worktree with `git worktree remove` and later reuse its name, Claude Code overwrites the `worktree-<name>` branch without checking for unmerged commits. Push or merge them first. If you've already lost commits, ask Claude to look for them with `git fsck --no-reflogs`.

Claude Code reopens an existing worktree at its old tip or resets it to the repository's default branch. That reset needs the default `"fresh"` [base](#choose-the-base-branch) and all of these conditions:

* The [sandbox](/docs/en/sandboxing#filesystem-isolation) isn't restricting file writes in your session, and neither the worktree's nor the main checkout's `.claude` settings files enable the sandbox.
* The worktree has no uncommitted changes or untracked files that git reports. Gitignored files don't count.
* It is still on the branch Claude Code created for it.
* It has no commits of its own, or its work was merged: its remote branch is deleted and its non-merge commits are already on the default branch.

Claude Code skips the reset in other cases too, such as when it can't verify the worktree's state or the name is a pull request or merge request reference.

If you use the sandbox with the `"fresh"` base, run `git fetch origin`, then pass a new name to `--worktree` to start from the latest default branch.

### Replace worktree creation with a hook

Configure a [`WorktreeCreate` hook](/docs/en/hooks#worktreecreate) to replace the default `git worktree` logic entirely, including placing worktrees somewhere other than `.claude/worktrees/`. For a complete example, see [Non-git version control](#non-git-version-control).

## What worktrees share with the main checkout

A worktree gets its own files and branch, but it shares the following with the main checkout:

* **The repository's `.git` directory**: git commands in a worktree write to the main repository's shared `.git` directory. With the [sandbox](/docs/en/sandbox-reference#filesystem-isolation) enabled, commands such as `git commit` work in a session at the worktree's root, which is where `--worktree` starts one. By default, they [fail with an `index.lock` error if you run `claude` in a subdirectory of the worktree](/docs/en/sandbox-troubleshooting#git-index-lock).
* **Plugins**: in a CLI session, plugins installed at [project scope](/docs/en/plugins/loading#find-where-a-plugin-is-enabled) from the main checkout also load in a worktree of the same repository when the worktree's `.claude/settings.json` file enables them.
* **Permission approvals**: choosing "Yes, and don't ask again" for a Bash command in a worktree session saves the rule to the main checkout's `.claude/settings.local.json`. The rule applies in the main checkout and in every other worktree of the repository, and it survives the worktree's removal.

  On Windows and in the other cases where Claude Code [doesn't use the repository root](/docs/en/settings#where-claude-code-looks-for-each-file), the rule stays with that worktree. See [where approvals are saved](/docs/en/permissions#permission-system).
* **Untracked skills, agents, and commands**: when the worktree checkout has no `.claude/skills` directory at its root, for example because your `.claude/skills` is gitignored, Claude Code loads the main checkout's [project skills](/docs/en/skills#where-skills-live) in the worktree session. In a worktree with its own `.claude/skills` directory, only that copy loads.

  The same read-through covers `.claude/agents` and `.claude/commands`. For skills, the read-through requires Claude Code v2.1.277 or later.

All of these apply whether you create the worktree with `--worktree` or with `git worktree add`.

### Worktree sessions from the desktop app

In a worktree session you start from the [desktop app](/docs/en/desktop#run-a-session-in-its-own-worktree), Claude Code uses both the main checkout and the worktree:

* **The main checkout's root**: Claude Code reads project configuration such as settings, hooks, skills, agents, commands, and [`.mcp.json`](/docs/en/mcp#project-scope) servers from this folder. Hook commands run in it, and `${CLAUDE_PROJECT_DIR}` points at it. See [where MCP servers start](/docs/en/desktop#where-mcp-servers-start-in-a-worktree-session).
* **The worktree**: `CLAUDE.md` files and `.claude/rules/` still load from this folder. In a hook, read the worktree's path from the [`cwd` input field](/docs/en/hooks#common-input-fields) to reach the files that Claude is working on.

Some of these sessions read project configuration and run hook commands in the worktree instead, such as an SSH session opened on a subfolder of the repository. `${CLAUDE_PROJECT_DIR}` then points at the worktree.

## Manage worktrees manually

Create worktrees with Git directly when you need to check out a specific existing branch or place the worktree outside the repository.

Create a worktree on a new branch:

```bash theme={null}
git worktree add ../project-feature-a -b feature-a
```

Create a worktree from an existing branch, replacing `fix-issue-456` with a branch that already exists in your repository:

```bash theme={null}
git worktree add ../project-bugfix fix-issue-456
```

Start Claude in the worktree:

```bash theme={null}
cd ../project-feature-a
claude
```

List your worktrees:

```bash theme={null}
git worktree list
```

Remove one when you're done with it:

```bash theme={null}
git worktree remove ../project-feature-a
```

See the [Git worktree documentation](https://git-scm.com/docs/git-worktree) for the full command reference.

## Non-git version control

Worktree isolation uses git by default. For SVN, Perforce, Mercurial, or other systems, configure [`WorktreeCreate` and `WorktreeRemove` hooks](/docs/en/hooks#worktreecreate) to provide custom creation and cleanup logic. Because the hook replaces the default git behavior, [`.worktreeinclude`](#copy-gitignored-files-into-worktrees) is not processed when you use `--worktree`. Copy any local configuration files inside your hook script instead.

This `WorktreeCreate` hook reads the worktree name from the JSON on stdin with `jq`, checks out a fresh SVN working copy, and prints the directory path so Claude Code can use it as the session's working directory. Add the configuration to your [`settings.json`](/docs/en/settings#where-settings-live):

```json theme={null}
{
  "hooks": {
    "WorktreeCreate": [
      {
        "hooks": [
          {
            "type": "command",
            "command": "bash -c 'NAME=$(jq -r .name); DIR=\"$HOME/.claude/worktrees/$NAME\"; svn checkout https://svn.example.com/repo/trunk \"$DIR\" >&2 && echo \"$DIR\"'"
          }
        ]
      }
    ]
  }
}
```

Pair it with a `WorktreeRemove` hook to clean up when the session ends. See the [hooks reference](/docs/en/hooks#worktreeremove) for the input schema.

A `WorktreeCreate` hook also lets you run [`/batch`](/docs/en/commands#all-commands) outside a git repository. Each `/batch` subagent then publishes its change with your project's version-control commands and, when it can't open a pull request, reports what it published instead. Running `/batch` outside a git repository requires Claude Code v2.1.281 or later.

## Troubleshooting

Claude Code reports the errors below when it creates a worktree, enters one at startup, or returns a resumed session to one.

### Claude Code can't enter the worktree at startup

When Claude Code can't enter the worktree directory at startup, it prints an error naming the path and exits with code 1. This can happen when a [`WorktreeCreate` hook](/docs/en/hooks#worktreecreate) prints something other than the directory it created, or when the directory was deleted after it was set up.

### Worktree creation fails on a symlinked path

Claude Code refuses to create a worktree when `.claude`, `.claude/worktrees`, or the worktree directory itself is a symlink, and the error names the symlinked path. Remove the symlink and retry. Before v2.1.212, if the repository already contained a committed symlink at one of those paths, worktree creation followed it and could create files outside the repository.

### A worktree Claude Code created has the original content of replaced objects

If your repository uses [`git replace`](https://git-scm.com/docs/git-replace), the files in a worktree that Claude Code creates hold the original objects' content rather than the replacements your `refs/replace/` entries name. Claude Code runs the git commands that check out the worktree's files with `GIT_NO_REPLACE_OBJECTS=1`, ignoring any value you exported for that variable.

To get the replaced content, [create the worktree yourself](#manage-worktrees-manually) with `git worktree add` and start Claude Code inside it.

### Git LFS files are pointer files in a worktree Claude Code created

If you set up [Git LFS](https://git-lfs.com) with `git lfs install --local`, a worktree that Claude Code creates contains LFS pointer files instead of the real files. The `--local` flag writes the LFS filter into the repository's own `.git/config` rather than your global git config. A plain `git lfs install` writes to your global config and isn't affected. The same applies to any other [filter driver](https://git-scm.com/docs/gitattributes) defined in the repository's own config.

Claude Code skips the repository's own filter drivers when it creates a worktree because a filter driver is a shell command, and anything that can write to the repository, including Claude, could have put one there. Before v2.1.247, Claude Code ran those drivers during worktree creation.

To get the real files, run `git lfs pull` inside the worktree.

Worktree creation can fail with these errors, each with its own fix:

* **`Could not read the repository git config to neutralize filter drivers`**: Claude Code couldn't read the repository's `.git/config`, for example because of its permissions. Fix that and retry.
* **`The repository git config defines a filter driver whose name cannot be neutralized (contains "=" or a newline)`**: rename or remove that filter driver in `.git/config` and retry.
* **`The repository git config has a conditional include (includeIf)`**: move the settings the `includeIf` in `.git/config` pulls in directly into that file, remove the `includeIf`, and retry. An `includeIf` in your global git config doesn't trigger this.
* **`Git was not run: the repository's own git config sets <key>`**: the message names a key that points Git LFS at a program to run, such as `lfs.customtransfer.<name>.path` or `lfs.standalonetransferagent`. If that setting is yours, move it to your global git config. If you don't recognize it, remove it from the repository's git config, since a tool or checkout you don't trust may have written it. Retry once the key is gone from the repository's config.

### Worktree creation fails in a partial clone

An error containing `This repository is a partial clone` means Claude Code couldn't fetch every git object the worktree's starting commit needs. Take the step in the message's sentence ending in `try again`. Then retry from the shell where you took it: run `claude --worktree`, or start `claude` there and ask again.

### `Can only use --worktree in a git repository`

This error means you passed `--worktree` in a directory that isn't a git checkout, and no [`WorktreeCreate` hook](#non-git-version-control) is active.

* In a folder with no version control, run `git init` there, create a first commit, then retry.
* In a checkout of another version control system, set up the hook the message suggests.
* To work in the directory directly, start Claude without `--worktree`.

### The worktree directory `belongs to a different repository`

The errors `belongs to a different repository` and `is a leftover worktree` both mean git ties the directory for the worktree name you passed to another location. This can happen after you copy or move a project.

Pass a different worktree name. If the directory has no work to keep and you didn't copy or move a project, you can remove the directory and retry the same name. After a copy or move, retrying the same name can fail with an `is already checked out` error.

### Claude Code refuses to use a worktree

An error starting `Refusing to use <path> as an isolation worktree` means Claude Code checked the directory's git identity before adopting it as a session's or subagent's isolated checkout, and declined it. The check runs whether Claude Code is creating the worktree, entering an existing one, or reusing one from an earlier run.

In most cases the rest of the message says the directory's git metadata resolves into the main checkout: for example, its `.git` file points at the main repository's own `.git` directory, or git resolves its working tree to the main checkout through a `core.worktree` redirect. From such a directory, an ordinary git command such as `git reset --hard` would act on the main checkout instead of the worktree. Claude Code also refuses when the directory has a `.git` entry it can't read, rather than assuming the worktree is safe.

A directory with no git metadata at all, such as one your [`WorktreeCreate` hook](#non-git-version-control) creates, passes the check only when no git repository contains it. If the hook creates the directory inside a repository, git resolves it to that repository's checkout and Claude Code refuses it with the `git resolves its working tree to` message, so have the hook create its directories outside any repository.

Claude Code leaves the refused directory in place, since it may hold work. Match the message to its recovery, whether it follows `Refusing to use <path>` or appears in a [resume message](#the-session-resumes-outside-its-worktree); some endings occur only in resume messages:

* **Says `launch from the parent checkout` or `Run the resume from the project checkout`**: you launched Claude Code from inside the worktree. Launch from the main checkout instead; the worktree needs no recreation.
* **Says `it cannot be resumed or re-entered`**: nothing in this session vouches for the worktree from where you launched. Recreate it; the directory and its work remain on disk for manual recovery, and when the worktree has a parent checkout, resuming from there also works.
* **Says `it contains the protected checkout`**: the refused directory is a parent of your main checkout, such as your home directory. Don't delete it. Change the worktree path, such as the path your `WorktreeCreate` hook returns or the `EnterWorktree` target, so the worktree doesn't contain the checkout.
* **Says `the protected checkout <path> has a .git entry that could not be examined` or `has git metadata that could not be resolved`**: the problem is the main checkout's git metadata, not the worktree's. Don't delete the worktree, and ignore the message's trailing advice to recreate it, which doesn't apply to these two endings. Repair the main checkout, for example a permissions problem or a git `dubious ownership` refusal on its `.git`, and retry.

  Before v2.1.302, with git 2.56 or later, the `could not be resolved` ending also appeared when the `<path>` after `the protected checkout` held a stray `.git` file. Stray here means the path on that file's `gitdir:` line doesn't lead to a valid git repository. To recover, [update Claude Code](/docs/en/setup#update-claude-code) and retry. When that `gitdir:` path no longer exists, you can also delete the `.git` file and retry.
* **Says `its recorded path`**: if you can't open a folder on that path, restore your access to it. Otherwise recreate the worktree at a local path. Claude Code doesn't resume into a worktree at a network path.
* **Any other ending**: the message names the problem and its fix, such as removing a `core.worktree` redirect or recreating the worktree; follow it. Before deleting a directory whose message says its git identity could not be verified, address the named cause first, for example a symbolic link in the worktree's path or git itself failing to run, since the directory may be healthy. When you do recreate, salvage any changes you need from the old directory first; it stays on disk.

### The session resumes outside its worktree

When you resume a session interactively and Claude Code can't return it to its worktree, Claude Code says so with one of the messages below. When Claude Code clears the worktree binding, it records the clear in the session transcript. If you [suppress transcript writes](/docs/en/sessions#where-transcripts-are-stored), the message says instead that the binding could not be cleared and that Claude Code will re-check the worktree on a later resume.

| Message starts with | What happened and what to do |
| :- | :- |
| `Your worktree <path> no longer exists` | The worktree directory was removed. The session continues in the current directory without isolation, and Claude Code clears the worktree binding. No action needed. |
| `Could not verify your worktree <path> this time` | Claude Code couldn't verify the worktree, usually for a transient reason; the binding is kept, and the session continues in the current directory without isolation. Resume again to retry; if it keeps happening, enter the worktree in a new session and match the refusal message under [Claude Code refuses to use a worktree](#claude-code-refuses-to-use-a-worktree), which can name the main checkout's metadata rather than the worktree's. |
| `Did not re-enter your worktree <path>` | Claude Code refused the worktree binding as unsafe; it clears the binding and the session continues without isolation. The message includes the specific refusal: match it under [Claude Code refuses to use a worktree](#claude-code-refuses-to-use-a-worktree), since the fix is recreation for some refusals and a path change for others. |
| `Could not re-enter your worktree <path>` | Claude Code couldn't vouch for the worktree from where you launched, most commonly because you launched from inside it; the binding is kept. The rest of the message names the fix; match it under [Claude Code refuses to use a worktree](#claude-code-refuses-to-use-a-worktree). |

In [non-interactive `-p` runs](/docs/en/headless) and the [Agent SDK](/docs/en/agent-sdk/sessions), the session continues without isolation when Claude Code prints a `Notice:` message on stderr. When it prints an `Error:` message, it refuses the resume and stops.

With `--output-format stream-json`, the refusal also arrives on stdout as a `result` message with subtype `error_during_execution` whose `errors` array carries the same text, so an Agent SDK application receives the reason rather than only a non-zero exit. Before v2.1.260, a worktree-resume refusal produced no `result` message.

The messages take different shapes from the interactive messages in the table:

* `Error: cannot resume into worktree <path>: ...This session was not started.` for a refusal the table shows as `Did not re-enter`. Claude Code clears the worktree binding before exiting, and the error says so; the next time you resume the conversation, the session continues in the current directory without worktree isolation. Before v2.1.260, Claude Code didn't write the cleared binding, so every retry of the same resume failed with the same error.

  If you [suppress transcript writes](/docs/en/sessions#where-transcripts-are-stored), the clear can't be saved. The error then says the same command will be refused again, and names `--fork-session` and starting a new conversation as ways to continue without the worktree.
* `Error: could not verify worktree <path> for this resume, so the resume was aborted...` for `Could not verify`
* `Error: ...The worktree binding is kept.` for `Could not re-enter`
* `Notice: the worktree <path> for this session no longer exists...` or `was partly removed...` for a removed worktree; Claude Code prints it and continues the session, as an interactive resume does

The refusal ending embedded in each error is shared with the interactive notices, so it still matches its entry under [Claude Code refuses to use a worktree](#claude-code-refuses-to-use-a-worktree).

In the stream-json result, [`startup_failure_reason`](/docs/en/agent-sdk/typescript#startup_failure_reason) is `worktree_unverified` for the `could not verify worktree` error and `worktree_resume_refused` for the `cannot resume into worktree` and `The worktree binding is kept` errors. An application can branch on it instead of matching the error text. Before v2.1.274, the result carried no `startup_failure_reason` field.

## See also

Worktrees handle file isolation. The related pages below cover delegating work into those isolated checkouts, passing findings between them, and switching between the sessions you create:

* [Subagents](/docs/en/sub-agents): delegate work to isolated agents within a session
* [Cross-session messaging](/docs/en/cross-session-messaging): let the sessions in your worktrees pass findings to each other
* [Agent teams](/docs/en/agent-teams): coordinate multiple Claude sessions automatically
* [Manage sessions](/docs/en/sessions): name, resume, and switch between conversations
* [Run a Desktop session in its own worktree](/docs/en/desktop#run-a-session-in-its-own-worktree): worktree-backed sessions in the desktop app