# Set up Claude Code for your organization
Source: https://code.claude.com/docs/en/admin-setup

A decision map for administrators deploying Claude Code, covering API providers, managed settings, policy enforcement, usage monitoring, and data handling.

Claude Code enforces organization policy through managed settings that take precedence over local developer configuration. You deliver those settings from the Claude admin console, your mobile device management (MDM) system, or a file on disk. The settings control which tools, commands, servers, and network destinations Claude can reach.

This page walks through the deployment decisions in order. Each row links to the section below and to the reference page for that area.

> [!NOTE]
>
> SSO, SCIM provisioning, and seat assignment are configured at the Claude account level. See the [Claude Enterprise Administrator Guide](https://claude.com/resources/tutorials/claude-enterprise-administrator-guide) and [seat assignment](https://support.claude.com/en/articles/11845131-use-claude-code-with-your-team-or-enterprise-plan) for those steps.

| Decision | What you're choosing | Reference |
| :- | :- | :- |
| [Choose your API provider](#choose-your-api-provider) | Where Claude Code authenticates and how it's billed | [Authentication](/docs/en/authentication), [Amazon Bedrock](/docs/en/amazon-bedrock), [Google Cloud's Agent Platform](/docs/en/google-vertex-ai), [Microsoft Foundry](/docs/en/microsoft-foundry) |
| [Decide how settings reach devices](#decide-how-settings-reach-devices) | How managed policy reaches developer machines | [Server-managed settings](/docs/en/server-managed-settings), [Delivery mechanisms](/docs/en/managed-settings#delivery-mechanisms) |
| [Decide what to enforce](#decide-what-to-enforce) | Which tools, commands, and integrations are allowed | [Permissions](/docs/en/permissions), [Sandboxing](/docs/en/sandboxing), [Sandbox policy](/docs/en/sandbox-admin-config) |
| [Set up usage visibility](#set-up-usage-visibility) | How you track spend and adoption | [Analytics](/docs/en/analytics), [Monitoring](/docs/en/monitoring-usage), [Costs](/docs/en/costs) |
| [Review data handling](#review-data-handling) | Data retention and compliance posture | [Data usage](/docs/en/data-usage), [Security](/docs/en/security) |

## Choose your API provider

Claude Code connects to Claude through one of several API providers. Your choice affects billing, authentication, which compliance posture you inherit, and which Claude Code features your developers can use.

| Provider | Choose this when |
| :- | :- |
| Claude for Teams / Enterprise | You want Claude Code and claude.ai under one subscription with no infrastructure to run. This is the default recommendation. |
| Claude Console | You're API-first or want pay-as-you-go billing |
| Amazon Bedrock | You want to inherit existing AWS compliance controls and billing |
| Google Cloud's Agent Platform | You want to inherit existing GCP compliance controls and billing |
| Microsoft Foundry | You want to inherit existing Azure compliance controls and billing |

[Cloud sessions](/docs/en/claude-code-on-the-web), [cloud scheduled tasks](/docs/en/routines), [Code Review](/docs/en/code-review), [Remote Control](/docs/en/remote-control), and the [Chrome extension](/docs/en/chrome) require a [Claude subscription](/docs/en/feature-availability#features-that-require-a-claude-subscription). If you deploy through Claude Console, Amazon Bedrock, Google Cloud's Agent Platform, or Microsoft Foundry, plan whether developers also need Claude for Teams or Enterprise seats.

To compare providers on billing, regions, and authentication, see the [enterprise deployment overview](/docs/en/third-party-integrations). Each provider's auth setup is in [Authentication](/docs/en/authentication).

Proxy and firewall requirements in [Network configuration](/docs/en/network-config) apply regardless of provider. If you want a single endpoint in front of multiple providers or centralized request logging, see [LLM gateway](/docs/en/llm-gateway).

## Decide how settings reach devices

Managed settings define organization policy. Claude Code checks the four sources in the table below in priority order. [How Claude Code combines managed sources](/docs/en/managed-settings#precedence-within-the-managed-tier) says which of them apply, what a policy helper changes, and how to compose every source. The table is the decision map.

| Mechanism | Delivery | Priority | Platforms |
| :- | :- | :- | :- |
| Server-managed | claude.ai admin console, or a self-hosted [Claude apps gateway](/docs/en/claude-apps-gateway) for gateway sign-ins | Highest | All |
| plist / registry policy | macOS: `com.anthropic.claudecode` plist Windows: `HKLM\SOFTWARE\Policies\ClaudeCode` | High | macOS, Windows |
| File-based managed | macOS: `/Library/Application Support/ClaudeCode/managed-settings.json` Linux and WSL: `/etc/claude-code/managed-settings.json` Windows: `C:\Program Files\ClaudeCode\managed-settings.json` | Medium | All |
| Windows user registry | `HKCU\SOFTWARE\Policies\ClaudeCode` | Lowest | Windows only |

Claude Code fetches server-managed settings at startup and refreshes them hourly during the session, with no endpoint infrastructure to deploy. Delivery through the claude.ai admin console requires a Claude for Teams or Enterprise plan. Deployments on Amazon Bedrock, Google Cloud's Agent Platform, or Microsoft Foundry can get the same remote delivery by running a [Claude apps gateway](/docs/en/claude-apps-gateway), or use one of the file-based or OS-level mechanisms instead.

If you set your provider or gateway at claude.ai under [**Organization settings > Desktop 3P**](https://claude.ai/admin-settings/desktop-deployment), see [which settings take priority](https://claude.com/docs/third-party/claude-desktop/admin-console-claude-code#which-settings-take-priority) in the Enterprise Admin Console guide.

If your organization mixes providers, configure [server-managed settings](/docs/en/server-managed-settings) for claude.ai users plus a [file-based or plist/registry fallback](/docs/en/managed-settings#delivery-mechanisms) so other users still receive managed policy.

The plist and HKLM registry locations work with any provider and resist tampering because they require admin privileges to write. The Windows user registry at HKCU is writable without elevation, so treat it as a convenience default rather than an enforcement channel.

By default, WSL reads only the Linux file path at `/etc/claude-code`. To extend your Windows registry and `C:\Program Files\ClaudeCode` policy to WSL on the same machine, set [`wslInheritsWindowsSettings: true`](/docs/en/settings-reference#wslinheritswindowssettings) in either of those admin-only Windows sources.

Whichever mechanism you choose, managed values take precedence over user and project settings, apart from a few security-sensitive [exceptions](/docs/en/settings#exceptions-to-managed-settings-precedence). Array settings such as `permissions.allow` and `permissions.deny` merge entries from [lower-precedence settings](/docs/en/settings#lists-merge-instead-of-overriding) into [the managed settings that apply](/docs/en/managed-settings#how-claude-code-combines-managed-sources), so developers can extend managed lists but not remove from them. For `fallbackModel`, `availableModels`, and [`modelPicker`](/docs/en/settings-reference#modelpicker), the managed value replaces lower layers rather than merging.

### WSL sessions in Claude Code Desktop

On Windows, [Claude Code Desktop can run Code sessions inside a WSL 2 distribution](/docs/en/desktop-wsl). The session's Claude Code process runs inside the distribution, so it resolves managed settings through the WSL discovery path above: Windows-only sources don't reach it unless `wslInheritsWindowsSettings: true` is deployed.

Claude Desktop turns off WSL sessions by default on devices it detects as organization-managed, for example when `C:\Program Files\ClaudeCode\managed-settings.json` exists. To turn them on, deploy a Windows registry policy, which requires Claude Desktop v1.19367.0 or later:

* Create a value named `disableWslSessions` under `HKLM\SOFTWARE\Policies\Claude` and set it to the `REG_SZ` string `false` or the `REG_DWORD` `0`. This value sits under the Claude Desktop policy key, separate from the `ClaudeCode` key that carries managed settings. Deploy the value under HKLM, which requires administrator privileges to write. A value under HKCU doesn't enable WSL sessions.
* Leave `C:\Program Files\ClaudeCode\managed-settings.json` in place if you deploy it. Once `disableWslSessions` is `false` under HKLM, Desktop allows WSL sessions even though that file is present.

Desktop reads the policy each time a WSL session starts, so you don't need to restart the app after deploying it.

If a device still refuses WSL sessions, open **Help > Troubleshooting > Show Logs in File Explorer** in Claude Desktop on that device, which saves a copy of its log folder to Downloads. Search `main.log` in that copy for `[wslPolicyGate] denying WSL session`. The reason for the denial follows in parentheses, such as `(cli-file-present)`.

After WSL sessions are enabled, extend your managed settings to them:

* Deploy `wslInheritsWindowsSettings: true` through the HKLM registry or the `C:\Program Files\ClaudeCode` file so WSL sessions inherit the same policy as host sessions.
* To verify that the settings apply, run `/status` in the [Claude Code CLI](/docs/en/quickstart) inside the WSL distribution and read the `Setting sources` line. To interpret the line, see [Read the source in /status](/docs/en/managed-settings#read-the-source-in-/status).

If you set Claude Desktop's [`allowedWorkspaceFolders`](https://claude.com/docs/third-party/claude-desktop/configuration#allowedworkspacefolders) key, read its `path` field's details for how the list applies to WSL sessions.

Processes inside the WSL 2 utility VM aren't visible to Windows-side endpoint detection sensors. To observe in-distro process and file activity, check your endpoint detection vendor's WSL guidance for a Linux sensor you can run inside the distribution and the exclusions it needs. To record Claude Code's tool calls in WSL sessions, set up [OpenTelemetry events](/docs/en/monitoring-usage#administrator-configuration).

## Decide what to enforce

Managed settings can lock down tools, turn on sandboxing, restrict MCP servers and plugin sources, and control which hooks run. Each row is a control surface with the setting keys that drive it.

| Control | What it does | Key settings |
| :- | :- | :- |
| [Permission rules](/docs/en/permissions) | Allow, ask, or deny specific tools and commands | `permissions.allow`, `permissions.deny` |
| [Permission lockdown](/docs/en/permissions#managed-only-settings) | Limit which [permission rules](/docs/en/settings-reference#allowmanagedpermissionrulesonly) from developers' settings apply. Disable `--dangerously-skip-permissions` | `allowManagedPermissionRulesOnly`, `permissions.disableBypassPermissionsMode` |
| [Starting permission mode](/docs/en/permission-modes#which-mode-a-session-starts-in) | Choose the permission mode your developers' terminal sessions start in instead of the built-in starting permission mode, or remove auto mode. [Switch permission modes](/docs/en/permission-modes#switch-permission-modes) lists when the VS Code extension reads a `defaultMode` you set | `permissions.defaultMode`, `permissions.disableAutoMode` |
| [Sandboxing](/docs/en/sandboxing) | OS-level filesystem and network isolation with domain allowlists | `sandbox.enabled`, `sandbox.network.allowedDomains` |
| [Managed policy CLAUDE.md](/docs/en/memory#deploy-organization-wide-claude-md) | Organization-wide behavioral guidance for Claude rather than a client-enforced rule | File at the managed policy path |
| [MCP server control](/docs/en/managed-mcp) | Restrict which MCP servers users can add or connect to, deploy a fixed set, or provide remote servers to every user alongside their own | `allowedMcpServers`, `deniedMcpServers`, `allowManagedMcpServersOnly`, `managedMcpServers`, or a deployed `managed-mcp.json` file |
| [Plugin marketplace control](/docs/en/plugins/org#restrict-what-users-can-install) | Restrict which marketplace sources users can add and install from, and reject the CLI flags that sideload plugins, agents, and MCP servers for a single run. Block [`command` plugin sources](/docs/en/plugins/marketplace-reference#command-plugin-source), and allowlist which marketplaces' plugins can be suggested in the terminal | `strictKnownMarketplaces`, `blockedMarketplaces`, `disableSideloadFlags`, `disableCommandPluginSources`, `pluginSuggestionMarketplaces` |
| [Customization lockdown](/docs/en/settings-reference#strictpluginonlycustomization) | Block skills, agents, hooks, and MCP servers from user and project sources. Locking skills also stops the [skills your developers enable on claude.ai](/docs/en/skills#where-synced-skills-load) from syncing | `strictPluginOnlyCustomization` |
| [Disable claude.ai sync](/docs/en/settings-reference#syncclaudeaiskills) | Stop terminal sessions from downloading the [skills](/docs/en/skills#how-synced-skills-behave) and [plugins](/docs/en/plugins/loading#synced-plugins) your developers enable on claude.ai. If you turn off the **Plugins and skills** setting for your organization on claude.ai, Claude Code stops syncing both. On v2.1.273 or later it also removes the ones it already synced. To stop either one and keep that setting on, set its key to `false` in managed settings | `syncClaudeAiSkills`, `syncClaudeAiPlugins` |
| [Hook restrictions](/docs/en/settings-reference#allowmanagedhooksonly) | Restrict which hooks run and restrict HTTP hook URLs; see [what runs under `allowManagedHooksOnly`](/docs/en/settings-reference#what-runs-under-allowmanagedhooksonly) for the full effect list | `allowManagedHooksOnly`, `allowedHttpHookUrls` |
| [Login method enforcement](/docs/en/settings-reference#forceloginmethod) | Restrict login to a specific method. The restriction applies across the VS Code extension, Agent SDK, `claude setup-token`, and `/install-github-app`. Don't rely on a `claudeai` or `console` value to block other logins at the terminal's interactive login screen, reached by `/login` or first-run onboarding. Before v2.1.212, only terminal logins applied this key or `forceLoginOrgUUID` | `forceLoginMethod` |
| [Login organization enforcement](/docs/en/settings-reference#forceloginorguuid) | Restrict claude.ai logins to your organization in the terminal, VS Code extension, and Agent SDK. Don't rely on this key to restrict the organization for Claude Console logins. Claude Code doesn't check it for [gateway](/docs/en/claude-apps-gateway) sign-in | `forceLoginOrgUUID` |
| [Credentials the login keys block](/docs/en/authentication#restrict-login-to-your-organization) | With either key set, sessions authenticated by `ANTHROPIC_API_KEY`, `ANTHROPIC_AUTH_TOKEN`, or `apiKeyHelper` are blocked at startup. Cloud provider sessions aren't affected unless one of those credentials, or an API key saved by an earlier Claude Console login, is also present | `forceLoginMethod`, `forceLoginOrgUUID` |
| [Provider restrictions](/docs/en/settings-reference#allowedproviders) | Limit which API providers a machine may use. Set the key in [endpoint-managed settings](/docs/en/managed-settings#choose-a-delivery-mechanism). Requires Claude Code v2.1.285 or later | `allowedProviders` |
| [Disable agent view](/docs/en/agent-view#how-background-sessions-are-hosted) | Turn off `claude agents`, `--bg`, `/background`, and the on-demand supervisor | `disableAgentView` |
| [Configure the corporate launcher](/docs/en/corporate-launcher) | Prefix the [background-agent supervisor](/docs/en/agent-view#how-background-sessions-are-hosted), its workers, and the [other covered background processes](/docs/en/corporate-launcher#what-the-launcher-covers) with a required corporate launcher instead of turning agent view off | `processWrapper` |
| [Model restrictions](/docs/en/model-config#restrict-model-selection) | `availableModels` filters which models appear in the picker. Adding `enforceAvailableModels` also constrains the auto-selected default model. See [surface coverage](/docs/en/model-config#surface-coverage) for how this setting reaches the CLI, web, and IDE | `availableModels`, `enforceAvailableModels` |
| [Effort cap](/docs/en/settings-reference#maxeffortlevel) | Cap the [effort level](/docs/en/model-config#adjust-effort-level) for every model or per model, on every provider | `maxEffortLevel` |
| [Version floor](/docs/en/settings-reference#minimumversion) | Prevent auto-update from installing below an org-wide minimum | `minimumVersion` |
| [Required version range](/docs/en/settings-reference#requiredminimumversion) | Refuse to start when the running version is outside an org-approved range | `requiredMinimumVersion`, `requiredMaximumVersion` |
| [Telemetry opt-out](/docs/en/data-usage#telemetry-services) | Turn off Anthropic-bound usage metrics, error reports, and surveys on every device | `env` with `CLAUDE_CODE_DISABLE_NONESSENTIAL_TRAFFIC` set to `1`; the linked section lists the per-category variables |

If your members sign in through claude.ai or the Anthropic API and you're on a Claude Enterprise plan, you can also govern models from your organization's admin settings without deploying anything:

* [Organization model restrictions](/docs/en/model-config#organization-model-restrictions): disable individual models. Enforced server-side.
* [Organization default model](/docs/en/model-config#organization-default-model): set which model new sessions start on. Members can still switch models. To return them to your default, turn on the override that section describes. To limit which models they can pick, use [organization model restrictions](/docs/en/model-config#organization-model-restrictions).
* [Organization effort limits](/docs/en/model-config#organization-effort-limits): cap effort levels per role.

None of these controls reach sessions on Amazon Bedrock, Google Cloud's Agent Platform, Microsoft Foundry, or [Claude Platform on AWS](/docs/en/claude-platform-on-aws). On those providers, use managed settings instead: `availableModels` for restrictions, `model` for a default, and [`maxEffortLevel`](/docs/en/settings-reference#maxeffortlevel) for an effort cap.

[Cloud sessions](/docs/en/claude-code-on-the-web) have their own admin surfaces on claude.ai:

* **Cloud environments page**: Owners create [organization-shared environments](/docs/en/cloud-environments#organization-shared-environments) that set the [network access level](/docs/en/cloud-environments#network-access), environment variables, and setup script for members' cloud sessions. Owners can also [turn off personal environments](/docs/en/cloud-environments#turn-off-personal-environments) there.
* **Default environment**: Owners choose the organization's default environment separately, at [claude.ai/admin-settings/claude-code](https://claude.ai/admin-settings/claude-code).
* **Git providers page**: see [Connected GitHub accounts](#connected-github-accounts) for the GitHub accounts linked to your organization.
* **Projects page**: Owners [turn Projects on or off](/docs/en/claude-projects#turn-projects-on-for-your-organization) for the organization.

Permission rules and sandboxing cover different layers. Denying WebFetch blocks Claude's fetch tool, but if Bash is allowed, `curl` and `wget` can still reach any URL. Bash sandboxing can limit which hosts those commands reach, but it [isn't a security boundary](/docs/en/sandboxing).

For the threat model these controls defend against, see [Security](/docs/en/security).

### Connected GitHub accounts

On Team and Enterprise plans, [**Organization settings > Git providers**](https://claude.ai/admin-settings/source-control) shows which GitHub organizations are linked through the [Claude GitHub App](https://github.com/apps/claude). Claude Code, [Claude Tag](https://claude.com/docs/claude-tag/admins/configure-github), and Claude Security share these links. To open the page, you need an [Owner role](/docs/en/server-managed-settings#access-control) or the [Claude Ship Admin permission](/docs/en/claude-ship#delegate-claude-ship-administration) in your Claude organization.

On Enterprise plans, the [Compliance API](https://platform.claude.com/docs/en/api/compliance/activities/list) activity types for linking and unlinking are `github_app_installation_linked` and `github_app_installation_unlinked`.

#### Link a GitHub account

By default, someone can link an account from the [Git providers page](https://claude.ai/admin-settings/source-control) or by connecting GitHub to Claude:

* **Owner connection**: an Owner or [Claude Ship admin](/docs/en/claude-ship#delegate-claude-ship-administration) clicks the **Connect** or **Add organization** button in the GitHub section, then installs the app on an organization that they own.
* **Member connection**: when a member [signs in with GitHub](/docs/en/web-quickstart#connect-github), Claude can link the accounts that they own where the app is already installed, including their personal account.

#### End a link to a GitHub account

With an [Owner role](/docs/en/server-managed-settings#access-control), you can end these links:

* **GitHub organization**: on the [Git providers page](https://claude.ai/admin-settings/source-control), open the organization's row menu and select the **Unlink from this workspace** option. The Claude GitHub App stays installed. To keep the organization from being linked again, [limit which accounts can be linked](#limit-which-github-accounts-can-be-linked) or uninstall the app from it on GitHub.
* **Personal account**: have the account's owner uninstall the app from it. If you [limit which accounts can be linked](#limit-which-github-accounts-can-be-linked), you can see linked personal accounts on the Git providers page and unlink them yourself.

#### Limit which GitHub accounts can be linked

To restrict which github.com organizations and personal accounts can be linked to your Claude organization, allow the ones you approve and turn on **Only allowed accounts can be linked**. For example, if you allow only `example-corp`, neither members nor Owners can link a member's personal account. Accounts that are already linked keep working until you unlink them, even if they aren't allowed.

When an account is linked, Claude can act on its repositories as the Claude GitHub App, for features such as [Code Review](/docs/en/code-review) and Claude Tag. Members can still connect GitHub to Claude while the setting is on. Their own cloud sessions use [each member's GitHub access](/docs/en/claude-code-on-the-web#github-authentication-options), so don't rely on this setting to limit which repositories those sessions reach.

**1. Allow organizations**

On a Team or Enterprise plan, an [Owner](/docs/en/server-managed-settings#access-control) can set this up. Open the GitHub section of [**Organization settings > Git providers**](https://claude.ai/admin-settings/source-control) in your browser and click **Choose organizations**. Select the organizations you approve in the table and click **Allow**. Include ones that are already linked, because they aren't allowed automatically.

**2. Allow other accounts by name**

To allow a personal account, or an organization that isn't in the table, click **Allow by name** and enter its GitHub username or organization name. If prompted, connect your own GitHub account first. You don't link any accounts by connecting from that prompt.

**3. Turn on the setting**

Above the table, turn on **Only allowed accounts can be linked**, which is off by default.

**4. Unlink accounts you don't approve**

When you unlink an account, features such as Code Review stop working on its repositories for your Claude organization. Scheduled tasks that a [Claude agent identity](https://claude.com/docs/claude-tag/concepts/agent-identity) runs on those repositories turn off. Members' own [cloud scheduled tasks](/docs/en/routines) stay on.

If your organization runs [Claude Approvals](/docs/en/approvals) on the account's repositories, [turn off Approvals](/docs/en/approvals-setup#turn-off-approvals) there before you unlink, or a required check can block merges.

To see the accounts that aren't allowed, expand **Not allowed** for organizations and **Linked personal accounts** for personal accounts. Select the linked accounts to remove and click **Unlink**, or click **Allow** for the ones to keep.

**5. Get allowed accounts linked**

If an allowed account shows **Not linked**, ask someone who owns it on GitHub to link it through an [Owner or member connection](#connected-github-accounts). For a member connection, have them [install the Claude GitHub App](https://github.com/apps/claude/installations/new) on the account first.

To take an account off the allowed list and keep its link, select it under **Allowed** and click **Disallow**. If you unlink an allowed account, it also comes off the allowed list.

## Set up usage visibility

The following table shows what each monitoring capability gives you and where it's available:

| Capability | What you get | Availability | Where to start |
| :- | :- | :- | :- |
| Usage monitoring | OpenTelemetry export of sessions, tools, and tokens | All providers | [Monitoring usage](/docs/en/monitoring-usage) |
| Analytics dashboard | Adoption and contribution metrics with a leaderboard on Teams / Enterprise; per-user usage and spend metrics on Console | Teams / Enterprise at [claude.ai/analytics](https://claude.ai/analytics/claude-code), Console at [platform.claude.com/claude-code](https://platform.claude.com/claude-code) | [Analytics](/docs/en/analytics) |
| Programmatic reporting | Per-user usage and cost data over an API | [Enterprise Analytics API](https://platform.claude.com/docs/en/api/admin/analytics) for Enterprise, [Claude Code Analytics API](https://platform.claude.com/docs/en/build-with-claude/claude-code-analytics-api) for Console | [Costs](/docs/en/costs#manage-costs-for-your-organization) |
| Spend controls | Spend limits and rate limits | [Organization settings](https://claude.ai/admin-settings/usage) for Teams / Enterprise, organization and workspace limits for Console; on third-party clouds, cloud budget controls or a [Claude apps gateway](/docs/en/claude-apps-gateway) with per-user [spend limits](/docs/en/claude-apps-gateway-spend-limits) | [Costs](/docs/en/costs#manage-costs-for-your-organization) |

On Teams and Enterprise, per-user usage and spend numbers come from the [spend report](https://support.claude.com/en/articles/12883420-view-usage-analytics-for-team-and-enterprise-plans) in your organization's analytics settings. Cloud providers expose spend through AWS Cost Explorer, GCP Billing, or Azure Cost Management. For planning enterprise budgets across Claude chat, Claude Code, and Cowork, see the [Claude Enterprise consumption guide](https://support.claude.com/en/articles/14782391-claude-enterprise-consumption-guide).

## Review data handling

On Team, Enterprise, Claude API, and cloud provider plans, Anthropic doesn't train models on your code or prompts. Your API provider determines retention and compliance posture.

| Topic | What to know | Where to start |
| :- | :- | :- |
| Data usage policy | What Anthropic collects, how long it's retained, what's never used for training | [Data usage](/docs/en/data-usage) |
| Zero Data Retention (ZDR) | Prompts and model responses generated during Claude Code sessions aren't stored by Anthropic after the response is returned, except where needed to comply with law or combat misuse. Available to qualified accounts on Claude for Enterprise | [Zero data retention](/docs/en/zero-data-retention) |
| HIPAA configuration | For Claude for Enterprise organizations that have HIPAA enabled. Some Claude Code features are turned off and others are off by default | [Set up Claude Code for a HIPAA-ready organization](/docs/en/hipaa-setup) |
| Security architecture | Network model, encryption, authentication, audit trail | [Security](/docs/en/security) |

If you need request-level audit logging or to route traffic by data sensitivity, we recommend you place a gateway between developers and your provider: a self-hosted [Claude apps gateway](/docs/en/claude-apps-gateway) records a per-request audit log with IdP identity, or you can use another [LLM gateway](/docs/en/llm-gateway). Sessions that go through a gateway aren't eligible for the HIPAA configuration. [Check how developers sign in and connect](/docs/en/hipaa-setup#check-how-developers-sign-in-and-connect) lists which sign-in and connection methods are. For regulatory requirements and certifications, see [Legal and compliance](/docs/en/legal-and-compliance).

## Verify and onboard

After configuring managed settings, have a developer run `/status` inside Claude Code in a terminal. On the **Status** tab, look for `Enterprise managed settings` in the [list of setting sources](/docs/en/managed-settings#read-the-source-in-/status).

Share these resources to help developers get started:

* [Quickstart](/docs/en/quickstart): first-session walkthrough from install to working with a project
* [Common workflows](/docs/en/common-workflows): patterns for everyday tasks like code review, refactoring, and debugging
* [Claude Code 101](https://academy.claude.com/courses/claude-code-101) and [Claude Code in Action](https://academy.claude.com/courses/claude-code-in-action): free self-paced courses on [Claude Academy](https://academy.claude.com/)

For login issues, point developers to [authentication troubleshooting](/docs/en/troubleshoot-install#login-and-authentication). The most common fixes are:

* Run `/logout` then `/login` to switch accounts
* Run `claude update` if the enterprise auth option is missing
* Restart the terminal after updating

If a developer sees "You haven't been added to your organization yet," confirm that you added them the way your [provisioning mode](https://support.claude.com/en/articles/13133195-set-up-jit-or-scim-provisioning) requires and that a seat is available.

## Next steps

With provider and delivery mechanism chosen, move on to detailed configuration:

* [Server-managed settings](/docs/en/server-managed-settings): deliver managed policy from the Claude admin console
* [All settings](/docs/en/settings-reference): every setting key, with where it goes and an example
* [Which value Claude Code uses](/docs/en/settings#which-value-claude-code-uses): the precedence rules across managed, project, local, and user settings
* [Manage plugins for your organization](/docs/en/plugins/org): install shared plugins on every machine through managed settings
* [Monorepos and large repos](/docs/en/large-codebases): per-directory configuration patterns for organizations deploying into a monorepo
* [Amazon Bedrock](/docs/en/amazon-bedrock), [Google Cloud's Agent Platform](/docs/en/google-vertex-ai), [Microsoft Foundry](/docs/en/microsoft-foundry): provider-specific deployment
* [Claude Enterprise Administrator Guide](https://claude.com/resources/tutorials/claude-enterprise-administrator-guide): SSO, SCIM, seat management, and rollout playbook