# Claude Code on Amazon Bedrock
Source: https://code.claude.com/docs/en/amazon-bedrock

Learn about configuring Claude Code through Amazon Bedrock, including setup, IAM configuration, and troubleshooting.

**Deploying Claude Code across your organization?** Talk to sales about enterprise plans, SSO, and centralized billing.

View plans
Contact sales

This page covers setting up Amazon Bedrock for the Claude Code CLI and IDE extensions.

> [!NOTE]
>
> To use Amazon Bedrock in the **Code** tab of the Claude Desktop app, you or your administrator configures the app:
>
> * **Your organization installed the app**: ask your administrator to [configure it for Amazon Bedrock](https://claude.com/docs/third-party/claude-desktop/bedrock)
> * **You install the app yourself**: follow the [single-machine setup steps](https://claude.com/docs/third-party/claude-desktop/installation#single-machine-setup) and enter the [connection and model values for Amazon Bedrock](https://claude.com/docs/third-party/claude-desktop/bedrock#configure-the-app)

## Prerequisites

Before configuring Claude Code with Amazon Bedrock, ensure you have:

* An AWS account with Amazon Bedrock access enabled
* Access to desired Claude models (for example, Claude Sonnet 4.6) in Amazon Bedrock
* AWS CLI installed and configured (optional - only needed if you don't have another mechanism for getting credentials)
* Appropriate IAM permissions

To sign in with your own Amazon Bedrock credentials, follow [Sign in with Amazon Bedrock](#sign-in-with-bedrock) below. To deploy Claude Code across a team, use the [manual setup](#set-up-manually) steps and [pin your model versions](#4-pin-model-versions) before rolling out.

## Sign in with Bedrock

If you have AWS credentials and want to start using Claude Code through Amazon Bedrock, the login wizard walks you through it. You complete the AWS-side prerequisites once per account; the wizard handles the Claude Code side.

**1. Enable Anthropic models in your AWS account**

In the [Amazon Bedrock console](https://console.aws.amazon.com/bedrock/), open the Model catalog, select an Anthropic model, and submit the use case form. Access is granted immediately after submission. See [Submit use case details](#1-submit-use-case-details) for AWS Organizations and [IAM configuration](#iam-configuration) for the permissions your role needs.

**2. Start Claude Code and choose Amazon Bedrock**

Run `claude`. At the login prompt, select **3rd-party platform**, then **Amazon Bedrock**. If you're already signed in and see the chat prompt instead, run `/setup-bedrock` to open the wizard. Until `CLAUDE_CODE_USE_BEDROCK=1` is set, Claude Code [hides the command from the command menu](/docs/en/commands#how-the-command-menu-matches-what-you-type); type it in full.

**3. Follow the wizard prompts**

Choose how you authenticate to AWS: an AWS profile detected from your `~/.aws` directory, an Amazon Bedrock API key, an access key and secret, or credentials already in your environment. The wizard asks for your region, verifies which Claude models your account can invoke, and lets you pin them. It saves the result to the `env` block of your [user settings file](/docs/en/settings), so you don't need to export environment variables yourself.

After you've signed in, run `/setup-bedrock` any time to reopen the wizard and change your credentials, region, or model pins. The model pin step starts from your currently pinned models. The wizard writes to `~/.claude/settings.json`, or to `$CLAUDE_CONFIG_DIR/settings.json` when [`CLAUDE_CONFIG_DIR`](/docs/en/env-vars#variables) is set.

## Set up manually

To configure Amazon Bedrock through environment variables instead of the wizard, for example in CI or a scripted enterprise rollout, follow the steps below.

### 1. Submit use case details

Before you invoke an Anthropic model for the first time, submit use case details. You do this once per AWS account.

1. Ensure you have the right IAM permissions described below
2. Go to the [Amazon Bedrock console](https://console.aws.amazon.com/bedrock/)
3. Select an Anthropic model from the **Model catalog**
4. Complete the use case form. Access is granted immediately after submission.

If you use AWS Organizations, you can submit the form once from the management account using the [`PutUseCaseForModelAccess` API](https://docs.aws.amazon.com/bedrock/latest/APIReference/API_PutUseCaseForModelAccess.html). This call requires the `bedrock:PutUseCaseForModelAccess` IAM permission. Approval extends to child accounts automatically.

### 2. Configure AWS credentials

Claude Code uses the default AWS SDK credential chain. If the machine already supplies credentials to that chain, such as an Amazon EC2 instance profile or Amazon ECS task credentials, skip to [step 3](#3-configure-claude-code).

AWS [warns against using an IAM user's access keys](https://docs.aws.amazon.com/cli/latest/userguide/cli-authentication-user.html) when you develop purpose-built software or work with real data. Set up your credentials with one of these methods:

* [`aws configure`](#use-aws-configure): save an IAM user's access key to a profile in your `~/.aws` directory
* [Access key environment variables](#export-an-access-key): set an access key, or temporary credentials with a session token, in the current shell only
* [SSO profile](#use-an-sso-profile): sign in through IAM Identity Center in your browser and get temporary credentials. Use this method if you access your AWS account through IAM Identity Center.
* [AWS Management Console credentials](#use-aws-management-console-credentials): sign in through your browser with your AWS Management Console credentials and get temporary credentials. AWS [recommends this method](https://docs.aws.amazon.com/signin/latest/userguide/command-line-sign-in.html) if you access your AWS account as the root user, as an IAM user, or through federation with IAM.
* [Amazon Bedrock API key](#use-an-amazon-bedrock-api-key): authenticate with a bearer token that works only for Amazon Bedrock, instead of AWS credentials

#### Use `aws configure`

Run `aws configure` and enter your access key ID, secret access key, and default region when prompted:

```bash theme={null}
aws configure
```

The AWS CLI saves the key to the `default` profile in `~/.aws/credentials`, where the credential chain reads it.

#### Export an access key

Export your access key as environment variables. `AWS_SESSION_TOKEN` is required only with temporary credentials, so leave that line out if your access key belongs to an IAM user:

> [tab] Bash or Zsh
>
> ```bash theme={null}
> export AWS_ACCESS_KEY_ID=your-access-key-id
> export AWS_SECRET_ACCESS_KEY=your-secret-access-key
> export AWS_SESSION_TOKEN=your-session-token
> ```

> [tab] PowerShell
>
> ```powershell theme={null}
> $env:AWS_ACCESS_KEY_ID = "your-access-key-id"
> $env:AWS_SECRET_ACCESS_KEY = "your-secret-access-key"
> $env:AWS_SESSION_TOKEN = "your-session-token"
> ```

#### Use an SSO profile

If you don't have an AWS SSO profile, create one with `aws configure sso`. The command prompts for your SSO start URL and SSO region. Get them from your AWS administrator, or [under **Access keys** in your AWS access portal](https://docs.aws.amazon.com/cli/latest/userguide/cli-configure-sso.html).

To use your SSO profile with Claude Code, sign in and set `AWS_PROFILE`. Replace `your-profile-name` with your profile's name before running these commands.

> [tab] Bash or Zsh
>
> ```bash theme={null}
> aws sso login --profile=your-profile-name
>
> export AWS_PROFILE=your-profile-name
> ```

> [tab] PowerShell
>
> ```powershell theme={null}
> aws sso login --profile=your-profile-name
>
> $env:AWS_PROFILE = "your-profile-name"
> ```

Claude Code requests role credentials from the IAM Identity Center region named by the profile's `sso_region`, which doesn't need to match the region you run Amazon Bedrock in.

#### Use AWS Management Console credentials

The `aws login` command requires AWS CLI 2.32.0 or later. For the IAM policy your identity needs, see the [AWS instructions for `aws login`](https://docs.aws.amazon.com/signin/latest/userguide/command-line-sign-in.html).

Run the command to sign in through your browser with your AWS Management Console credentials:

```bash theme={null}
aws login
```

The session is valid for up to 12 hours, after which you run `aws login` again.

#### Use an Amazon Bedrock API key

An Amazon Bedrock API key is a bearer token that authenticates your requests in place of AWS credentials. AWS issues [two types of key](https://docs.aws.amazon.com/bedrock/latest/userguide/api-keys.html):

* **Short-term keys**: last up to 12 hours. AWS prefers them over long-term keys for production environments.
* **Long-term keys**: last until an expiration date you set. AWS recommends them only for exploration.

Export the key as `AWS_BEARER_TOKEN_BEDROCK`:

> [tab] Bash or Zsh
>
> ```bash theme={null}
> export AWS_BEARER_TOKEN_BEDROCK=your-bedrock-api-key
> ```

> [tab] PowerShell
>
> ```powershell theme={null}
> $env:AWS_BEARER_TOKEN_BEDROCK = "your-bedrock-api-key"
> ```

When `AWS_BEARER_TOKEN_BEDROCK` is set, Claude Code authenticates with the key. [Learn more about Amazon Bedrock API keys](https://aws.amazon.com/blogs/machine-learning/accelerate-ai-development-with-amazon-bedrock-api-keys/).

#### Credential caching and resolution timeout

Claude Code resolves the AWS default credential provider chain once and keeps the resolved credentials in memory. It reuses them until five minutes before they expire, or for one hour when they carry no expiration, so an SSO-backed profile requests credentials from IAM Identity Center about once per credential lifetime. A credential error from the API clears the cache, and the retry resolves fresh credentials.

The cache covers every credential method listed at the start of this step except an Amazon Bedrock API key, which doesn't use the provider chain. To resolve the chain on every request instead, set [`CLAUDE_CODE_SKIP_AWS_CRED_CACHE=1`](/docs/en/env-vars).

The resolve that fills the cache times out after 60 seconds. If a step in the chain stalls, for example a `credential_process` helper that waits for input it can't receive, the request fails with [`AWS default-chain credential resolve timed out`](/docs/en/errors#aws-default-chain-credential-resolve-timed-out). If your chain runs an interactive sign-in that legitimately needs longer, such as browser-based SSO with MFA through a wrapper like `aws-vault`, raise the limit in milliseconds with [`CLAUDE_CODE_AWS_CHAIN_RESOLVE_TIMEOUT_MS`](/docs/en/env-vars). With `CLAUDE_CODE_SKIP_AWS_CRED_CACHE=1` set, each API request resolves the chain without this limit.

Except when you authenticate with an Amazon Bedrock API key, the [setup wizard](#sign-in-with-bedrock) applies the same limit to each AWS call it makes while verifying your credentials, and to the credential lookup before each model check. During credential verification, a check that exceeds it fails with [`Timed out after 60s waiting for AWS`](/docs/en/errors#bedrock-setup-verification-timed-out-waiting-for-aws).

#### Advanced credential configuration

Claude Code supports automatic credential refresh for AWS SSO and corporate identity providers. Add these settings to your Claude Code settings file (see [Settings](/docs/en/settings) for file locations).

These two settings have different trigger conditions:

* **`awsAuthRefresh`**: runs only when Claude Code detects that your AWS credentials are expired, either locally based on their timestamp or when the API returns a credential error, then retries the request with refreshed credentials.
* **`awsCredentialExport`**: runs at session start and on each credential reload, even when the credentials in your AWS default credential provider chain are still valid. Use this when your Amazon Bedrock account requires cross-account credentials that differ from the ones the default provider chain would resolve.

Before running the `awsAuthRefresh` command, Claude Code makes an STS `GetCallerIdentity` call to confirm that your credentials are actually expired, and skips the command when they still work. Claude Code sends this check through your [proxy configuration](/docs/en/network-config#proxy-configuration), honoring `HTTPS_PROXY` and `NO_PROXY`.

##### Refresh credentials with `awsAuthRefresh`

Use the `awsAuthRefresh` setting for a command that modifies the `.aws` directory, such as a browser-based SSO sign-in. In an interactive session, you see the command's output, such as a URL or code. You can't type input to the command.

This example runs `aws sso login` for the `myprofile` profile:

```json theme={null}
{
  "awsAuthRefresh": "aws sso login --profile myprofile",
  "env": {
    "AWS_PROFILE": "myprofile"
  }
}
```

##### Export credentials with `awsCredentialExport`

Use the `awsCredentialExport` setting for a command that prints credentials. Claude Code captures the output without showing it. Claude Code runs the command without a terminal (TTY) on standard input, output, or error.

The command must output JSON in this format:

```json theme={null}
{
  "Credentials": {
    "AccessKeyId": "value",
    "SecretAccessKey": "value",
    "SessionToken": "value",
    "Expiration": "2026-01-01T00:00:00Z"
  }
}
```

The flat output from `aws configure export-credentials --format process` is also accepted, with the same keys at the top level instead of nested under `Credentials`.

`Expiration` is optional. When the command returns a valid ISO 8601 `Expiration`, Claude Code caches the credentials until five minutes before that time. Without it, credentials are cached for one hour.

### 3. Configure Claude Code

Set the following environment variables to enable Amazon Bedrock:

> [tab] Bash or Zsh
>
> ```bash theme={null}
> # Enable Bedrock integration
> export CLAUDE_CODE_USE_BEDROCK=1
> export AWS_REGION=us-east-1  # optional if your AWS profile already sets a region
>
> # Optional: Override the AWS region for the small/fast model (Bedrock and Mantle).
> # On Bedrock, has no effect without ANTHROPIC_DEFAULT_HAIKU_MODEL
> # or the deprecated ANTHROPIC_SMALL_FAST_MODEL set.
> export ANTHROPIC_SMALL_FAST_MODEL_AWS_REGION=us-west-2
>
> # Optional: Override the Bedrock endpoint URL for custom endpoints or gateways
> # export ANTHROPIC_BEDROCK_BASE_URL=https://bedrock-runtime.us-east-1.amazonaws.com
> ```

> [tab] PowerShell
>
> ```powershell theme={null}
> # Enable Bedrock integration
> $env:CLAUDE_CODE_USE_BEDROCK = "1"
> $env:AWS_REGION = "us-east-1"  # optional if your AWS profile already sets a region
>
> # Optional: Override the AWS region for the small/fast model (Bedrock and Mantle).
> # On Bedrock, has no effect without ANTHROPIC_DEFAULT_HAIKU_MODEL
> # or the deprecated ANTHROPIC_SMALL_FAST_MODEL set.
> $env:ANTHROPIC_SMALL_FAST_MODEL_AWS_REGION = "us-west-2"
>
> # Optional: Override the Bedrock endpoint URL for custom endpoints or gateways
> # $env:ANTHROPIC_BEDROCK_BASE_URL = "https://bedrock-runtime.us-east-1.amazonaws.com"
> ```

When enabling Amazon Bedrock for Claude Code, keep the following in mind:

* You only need to set `AWS_REGION` to override your AWS profile's region or when your profile has no region. Claude Code resolves the region in this order:

  * `AWS_REGION`
  * `AWS_DEFAULT_REGION`
  * the `region` set on your active AWS profile, read from the AWS shared credentials file first and then the shared config file, matching AWS SDK precedence
  * `us-east-1`

  If a value from any of these sources isn't shaped like a region name, Claude Code treats it as unset and continues down the order. For example, Claude Code treats a value containing a slash, dot, or space as unset.

  The active profile is `AWS_PROFILE` if set, otherwise `default`. Set `AWS_SHARED_CREDENTIALS_FILE` or `AWS_CONFIG_FILE` to point at non-default file paths.

  Run `/status` to see the resolved region. When the region came from your AWS config files or the default fallback, Claude Code also notes the source in the `/status` output.
* When using Amazon Bedrock, the `/logout` command is unavailable since authentication is handled through AWS credentials.
* The WebSearch tool is not available on Amazon Bedrock. See [WebSearch tool behavior](/docs/en/tools-reference#websearch-tool-behavior).
* You can use settings files for environment variables like `AWS_PROFILE` that you don't want to leak to other processes. See [Settings](/docs/en/settings) for more information.

### 4. Pin model versions

> [!WARNING]
>
> Pin specific model versions when deploying to multiple users. Without pinning, model aliases such as `sonnet` and `opus` resolve to Claude Code's built-in default for Amazon Bedrock, which can lag the newest release and may not yet be available in your account. Claude Code [falls back](#startup-model-checks) to an earlier or lower-tier model at startup when the default is unavailable, but pinning lets you control when your users move to a new model.
>
> Claude Opus 5.6 has data retention requirements. Before you deploy, read [Data retention on Amazon Bedrock](#data-retention-on-amazon-bedrock).

To pin a model version, set the `ANTHROPIC_DEFAULT_*_MODEL` environment variables to specific Amazon Bedrock model IDs.

For each alias's default version on Amazon Bedrock, see [Model aliases](/docs/en/model-config#model-aliases). To use Haiku 5.5 on the Invoke API with v2.1.293 or later, pass its [Anthropic model ID](#map-each-model-version-to-an-inference-profile): `claude --model claude-haiku-5-5`.

This example pins each alias to a specific version:

> [tab] Bash or Zsh
>
> ```bash theme={null}
> export ANTHROPIC_DEFAULT_OPUS_MODEL='us.anthropic.claude-opus-4-8'
> export ANTHROPIC_DEFAULT_SONNET_MODEL='us.anthropic.claude-sonnet-4-6'
> export ANTHROPIC_DEFAULT_HAIKU_MODEL='us.anthropic.claude-haiku-4-5-20251001-v1:0'
> ```

> [tab] PowerShell
>
> ```powershell theme={null}
> $env:ANTHROPIC_DEFAULT_OPUS_MODEL = "us.anthropic.claude-opus-4-8"
> $env:ANTHROPIC_DEFAULT_SONNET_MODEL = "us.anthropic.claude-sonnet-4-6"
> $env:ANTHROPIC_DEFAULT_HAIKU_MODEL = "us.anthropic.claude-haiku-4-5-20251001-v1:0"
> ```

These IDs use the `us.` cross-region inference profile prefix. If you use a different region prefix or application inference profiles, adjust accordingly. In AWS GovCloud regions, use the `us-gov.` prefix.

To keep the built-in default models and change only their preferred prefix, set [`ANTHROPIC_BEDROCK_REGION_PREFIX`](#cross-region-inference-profile-prefixes) instead of pinning. The difference shows in what the `opus` alias resolves to:

| You set | The `opus` alias resolves to |
| :- | :- |
| `ANTHROPIC_DEFAULT_OPUS_MODEL='us.anthropic.claude-opus-4-8'` | `us.anthropic.claude-opus-4-8`, the exact ID you pinned |
| `ANTHROPIC_BEDROCK_REGION_PREFIX=global` | `global.anthropic.claude-opus-5-6`, the built-in default with your preferred prefix |

For current and legacy model IDs, see [Models overview](https://platform.claude.com/docs/en/about-claude/models/overview). For the full list of pinning environment variables, see [Model configuration](/docs/en/model-config#pin-models-for-third-party-deployments).

After you pin, you can also [hide older versions from the `/model` picker](/docs/en/model-config#model-picker-with-a-pinned-model).

Claude Code uses these default models when no pinning variables are set:

| Model type | Default model |
| :- | :- |
| Primary model | Opus 5.6, for example `us.anthropic.claude-opus-5-6` in a `us-*` region on the Invoke API |
| Small/fast model | Sonnet 5.6 on the Invoke API, for example `us.anthropic.claude-sonnet-5-6` in a `us-*` region |

On the Invoke API, your region can keep you on an older model version. See [When a default model would run outside your region](#when-a-default-model-would-run-outside-your-region).

Background tasks such as session title generation use the small/fast model, normally a Haiku-class model. On the Invoke API, Claude Code uses the default Sonnet model for background tasks because Haiku may not be enabled in every account or region. In a session that uses only [Mantle](#use-the-mantle-endpoint), background tasks use the primary model. Two selections change which model carries them:

* When you select a primary model with `--model`, `ANTHROPIC_MODEL`, or the `model` setting, background tasks use that model. When Claude Code starts the session on the model you set with [`ANTHROPIC_DEFAULT_MODEL`](/docs/en/model-config#set-a-default-model-for-new-sessions), background tasks use that model too. Setting `ANTHROPIC_DEFAULT_OPUS_MODEL` without `ANTHROPIC_DEFAULT_SONNET_MODEL` also counts as a selection, because the built-in Sonnet model may not be enabled in an account that steers its own Opus.
* To use Haiku for background tasks, set `ANTHROPIC_DEFAULT_HAIKU_MODEL` to a model ID that is available in your account.

> [!WARNING]
>
> Opus models have a higher per-token price than Sonnet models, so if you don't pin a primary model, you're billed at the Opus rate. To use Sonnet as the primary model, do either of these:
>
> * Set `ANTHROPIC_MODEL` to a full Sonnet model ID.
> * On the Invoke API, set `ANTHROPIC_DEFAULT_SONNET_MODEL` and leave `ANTHROPIC_DEFAULT_OPUS_MODEL` unset. This works only while [allowlist enforcement for the Default model](/docs/en/model-config#enforce-the-allowlist-for-the-default-model) is off.

To customize models further, use one of these methods:

> [tab] Bash or Zsh
>
> ```bash theme={null}
> # Using inference profile ID
> export ANTHROPIC_MODEL='us.anthropic.claude-sonnet-4-6'
> export ANTHROPIC_DEFAULT_HAIKU_MODEL='us.anthropic.claude-haiku-4-5-20251001-v1:0'
>
> # Using application inference profile ARN
> export ANTHROPIC_MODEL='arn:aws:bedrock:us-east-2:your-account-id:application-inference-profile/your-model-id'
>
> # Optional: Disable prompt caching if needed
> # export DISABLE_PROMPT_CACHING=1
>
> # Optional: Request 1-hour prompt cache TTL instead of the 5-minute default
> # export ENABLE_PROMPT_CACHING_1H=1
> ```

> [tab] PowerShell
>
> ```powershell theme={null}
> # Using inference profile ID
> $env:ANTHROPIC_MODEL = "us.anthropic.claude-sonnet-4-6"
> $env:ANTHROPIC_DEFAULT_HAIKU_MODEL = "us.anthropic.claude-haiku-4-5-20251001-v1:0"
>
> # Using application inference profile ARN
> $env:ANTHROPIC_MODEL = "arn:aws:bedrock:us-east-2:your-account-id:application-inference-profile/your-model-id"
>
> # Optional: Disable prompt caching if needed
> # $env:DISABLE_PROMPT_CACHING = "1"
>
> # Optional: Request 1-hour prompt cache TTL instead of the 5-minute default
> # $env:ENABLE_PROMPT_CACHING_1H = "1"
> ```

The 1-hour cache TTL is billed at a higher rate than the 5-minute default. See [cache lifetime](/docs/en/prompt-caching#cache-lifetime). To set different TTLs for your main conversation and for the requests Claude Code makes outside it, [choose the TTL yourself](/docs/en/prompt-caching#choose-the-ttl-yourself).

> [!NOTE]
>
> Prompt caching may not be available in all Amazon Bedrock regions. If cache token counts stay at zero, check [supported models, regions, and limits](https://docs.aws.amazon.com/bedrock/latest/userguide/prompt-caching.html#prompt-caching-models) in the Amazon Bedrock documentation.

#### Data retention on Amazon Bedrock

Claude Opus 5.6, the [default Opus model](/docs/en/model-config#model-aliases) where your AWS region offers it, is a [Covered Model](https://platform.claude.com/docs/en/manage-claude/api-and-data-retention#model-specific-data-retention-requirements). Unless Anthropic or AWS has confirmed that your account can use it with zero data retention, it runs only in a [data retention mode](https://docs.aws.amazon.com/bedrock/latest/userguide/data-retention.html) that retains prompts and responses:

* If your account already has data retention turned on, for example to use Claude Fable, your prompts and responses are retained once Claude Code starts using this model.
* If it's turned off and your account isn't confirmed for zero data retention, Amazon Bedrock rejects requests to this model.

To use the model with data retention, [turn on the `aws_review` mode](https://docs.aws.amazon.com/bedrock/latest/userguide/data-retention.html) in each AWS Region you use. In this mode, AWS can review your prompts and responses. For AWS GovCloud (US), see [who can use the model there](https://platform.claude.com/docs/en/build-with-claude/claude-on-amazon-bedrock-legacy#data-retention) instead.

If you need zero data retention, do both of these:

* **Get a confirmation**: stay on Claude Opus 5.5 until your AWS or Anthropic account team confirms your account. Also ask them to confirm that zero data retention is in effect in your account for Opus 5.5 and any other model your sessions use.
* **Pin Opus 5.5 for your users**: set the `ANTHROPIC_DEFAULT_OPUS_MODEL` variable in [managed settings](/docs/en/managed-settings) to an ID such as `us.anthropic.claude-opus-5-5`. On [Mantle](#select-a-mantle-model), omit the `us.` prefix.

#### Map each model version to an inference profile

The `ANTHROPIC_DEFAULT_*_MODEL` environment variables configure one inference profile per model family. If your organization needs to expose several versions of the same family in the `/model` picker, each routed to its own application inference profile ARN, use the `modelOverrides` setting in your [settings file](/docs/en/settings#where-settings-live) instead.

This example maps two Opus versions to distinct ARNs:

```json theme={null}
{
  "modelOverrides": {
    "claude-opus-4-7": "arn:aws:bedrock:us-east-2:123456789012:application-inference-profile/opus-47-prod",
    "claude-opus-4-6": "arn:aws:bedrock:us-east-2:123456789012:application-inference-profile/opus-46-prod"
  }
}
```

When a user selects one of these versions in `/model`, Claude Code calls Amazon Bedrock with the mapped ARN. See [Override model IDs per version](/docs/en/model-config#override-model-ids-per-version) for details on how overrides interact with `availableModels` and other model settings.

## Startup model checks

At startup, Claude Code checks that your account can use the models it plans to run. The result depends on whether you [pinned a model version](#4-pin-model-versions):

* **You pinned an older model version**: if your account can invoke the newer version under the same [prefix](#cross-region-inference-profile-prefixes) as your pin, such as `eu.`, Claude Code prompts you to update the pin. If you accept, Claude Code writes the new model ID to your [user settings file](/docs/en/settings) and restarts.
* **You didn't pin, and the default model isn't available**: Claude Code shows a notice and uses an earlier model version for that session, or a Sonnet model if no Opus version is available. To stop the notice, enable the model that it names or pin a version of that model.
* **You didn't pin, and you have no quota for the default model**: requests can fail until you raise the quota or [pin a model version](#4-pin-model-versions).

Claude Code doesn't check or prompt for these pins:

* A pin in the `env` block of [managed settings](/docs/en/managed-settings)
* On v2.1.354 or later, a pin in the `env` block of project settings, local settings, or settings that you pass with `--settings`
* A pin that points to an [application inference profile ARN](#map-each-model-version-to-an-inference-profile), because your administrator manages it

### When a default model would run outside your region

On the Invoke API, Claude Code can keep an older model version under a regional [prefix](#cross-region-inference-profile-prefixes):

* **With an EU or Asia Pacific prefix**: Opus 5.5 and Sonnet 4.5 each stay the default until your account lists the 5.6 version under a regional prefix.
* **If you see `<model> would run outside your AWS region`**: the session uses an older version.

Requests can still go to a `global.` inference profile, for example:

* You or your settings select a later model version by its Anthropic model ID
* Your account lists Opus 5.5 and 5.6, or Sonnet 4.5 and 5.6, only under `global.`
* The [startup checks](#startup-model-checks) time out and your prefix isn't an EU or Asia Pacific one

To control the prefix in terminal sessions, [pin a model ID](#4-pin-model-versions).

### Start a session on a specific model

If you [start a session](/docs/en/model-config#setting-your-model) on a specific Sonnet or Opus version, such as with `--model`, Claude Code pins the matching alias to that version for the session. It also skips the startup check for the default that your model replaces. An alias that you already pinned keeps its version.

These don't act as pins when you start a session on them:

* A model alias such as `opus`
* A model ID Claude Code doesn't recognize, such as an application inference profile ARN

### Remembered model refusals

When the startup model checks find a model your account can't invoke, Claude Code can remember the refusal on this machine for up to a day. If your administrator re-enables a current default model, start Claude Code at least ten minutes after the last check to use the model again. To stop Claude Code from remembering refusals, set [`CLAUDE_CODE_SKIP_MODEL_ACCESS_MEMORY=1`](/docs/en/env-vars).

### When your organization enforces a model allowlist

To limit the startup model checks and their [fallback](#startup-model-checks) to models your `availableModels` list permits, set [`enforceAvailableModels`](/docs/en/model-config#enforce-the-allowlist-for-the-default-model) in managed settings. This applies on the Amazon Bedrock Invoke API and requires Claude Code v2.1.287 or later.

The checks compare each entry with the inference profile ID they would send, including its [region prefix](#cross-region-inference-profile-prefixes), so write the list in those IDs.

This example permits Opus 4.8 and Sonnet 4.5 for a deployment whose models resolve to `us.` profiles:

```json theme={null}
{
  "availableModels": ["us.anthropic.claude-opus-4-8", "us.anthropic.claude-sonnet-4-5-20250929-v1:0"],
  "enforceAvailableModels": true
}
```

For aliases, version prefixes, and `modelOverrides` entries, see [Pin models for third-party deployments](/docs/en/model-config#pin-models-for-third-party-deployments).

### When a model is disabled mid-session

When Amazon Bedrock rejects your session's model as unavailable to your account, Claude Code switches your session to another model, and you can keep working. You see a message that starts with `Switched to <fallback> because <model> is not available`.

If you configured a [fallback model chain](/docs/en/model-config#fallback-model-chains), Claude Code switches to your configured fallback instead.

Without a chain, the cases where the request fails include the following:

* Your session is on a [pinned model](#4-pin-model-versions) or an [application inference profile ARN](#map-each-model-version-to-an-inference-profile)
* Your session is still on the [specific Sonnet or Opus version you started it on](#start-a-session-on-a-specific-model), such as with the `--model` flag
* In this session, you last set `/model` to a specific [non-default](#4-pin-model-versions) Sonnet or Opus version, such as Opus 4.8
* None of the [models Claude Code tries](#startup-model-checks) is available. In [auto mode](/docs/en/permission-modes#enable-auto-mode-on-bedrock-agent-platform-or-foundry), Claude Code only switches to a model auto mode supports on Amazon Bedrock.

If the request fails because the model is unavailable, run [`/model`](/docs/en/model-config#setting-your-model), highlight a model your account can use, and press `s` to switch this session. A `403` shows as [AWS authentication failed](/docs/en/errors#aws-authentication-failed).

To have rejected requests fail instead of switching, set [`CLAUDE_CODE_DISABLE_MODEL_ACCESS_FALLBACK=1`](/docs/en/env-vars) and remove any fallback model chain you configured.

## Cross-region inference profile prefixes

On the Amazon Bedrock [Invoke API](https://docs.aws.amazon.com/bedrock/latest/APIReference/API_runtime_InvokeModelWithResponseStream.html), Claude Code resolves its built-in default models to [cross-region inference profile](https://docs.aws.amazon.com/bedrock/latest/userguide/inference-profiles-support.html) IDs; to route model versions through your own inference profiles instead, see [Map each model version to an inference profile](#map-each-model-version-to-an-inference-profile). This table shows the prefix Claude Code prefers for each resolved AWS region:

| AWS region | Prefix |
| :- | :- |
| `us-gov-*` (AWS GovCloud) | `us-gov.` |
| `us-*` | `us.` |
| `eu-*` | `eu.` |
| `ap-*` | `apac.` |
| All other regions | `global.` |

Set `ANTHROPIC_BEDROCK_REGION_PREFIX` to choose the prefix Claude Code tries first. Valid values are `us`, `eu`, `apac`, `jp`, `au`, and `global`. For example, set it to `global` when your account has `global.` profiles enabled but Claude Code would derive a geography-specific one from your AWS region.

This example routes the default models through `global.` profiles:

> [tab] Bash or Zsh
>
> ```bash theme={null}
> export ANTHROPIC_BEDROCK_REGION_PREFIX=global
> # In a us-* region, the primary model now resolves to
> # global.anthropic.claude-opus-5-6 instead of us.anthropic.claude-opus-5-6
> ```

> [tab] PowerShell
>
> ```powershell theme={null}
> $env:ANTHROPIC_BEDROCK_REGION_PREFIX = "global"
> # In a us-* region, the primary model now resolves to
> # global.anthropic.claude-opus-5-6 instead of us.anthropic.claude-opus-5-6
> ```

The preferred prefix is a preference, not a guarantee, whether it comes from your region or from the variable. How Claude Code applies it depends on whether it can check profile availability in your account:

* When Claude Code can [list the inference profiles](#iam-configuration) in your account, it resolves each model in this order:
  1. The profile with your preferred prefix.
  2. Any matching profile, for a model that has no profile with that prefix.
  3. The built-in model ID with your preferred prefix, for a model that has no matching profile at all. Claude Code applies this ID without checking availability at this step; the [startup model checks](#startup-model-checks) still cover the session's default models.
* When profile discovery is unavailable, Claude Code applies the prefix without checking availability. If your account doesn't have inference profiles with that prefix enabled, requests fail with a 400 error.

Claude Code doesn't rewrite Amazon Bedrock inference profile IDs or ARNs you configure yourself, or [`modelOverrides`](#map-each-model-version-to-an-inference-profile) values; Anthropic-format model IDs resolve through [the same mapping as the `/model` picker](#map-each-model-version-to-an-inference-profile). Claude Code also ignores the variable in two cases:

* In AWS GovCloud regions, Claude Code always uses `us-gov.`, the only prefix that routes within the GovCloud partition.
* When you set a value that isn't one of the valid values, Claude Code falls back to the region-derived preferred prefix.

## IAM configuration

Create an IAM policy with the required permissions for Claude Code:

```json theme={null}
{
  "Version": "2012-10-17",
  "Statement": [
    {
      "Sid": "AllowModelAndInferenceProfileAccess",
      "Effect": "Allow",
      "Action": [
        "bedrock:InvokeModel",
        "bedrock:InvokeModelWithResponseStream",
        "bedrock:ListInferenceProfiles",
        "bedrock:GetInferenceProfile"
      ],
      "Resource": [
        "arn:aws:bedrock:*:*:inference-profile/*",
        "arn:aws:bedrock:*:*:application-inference-profile/*",
        "arn:aws:bedrock:*:*:foundation-model/*"
      ]
    },
    {
      "Sid": "AllowMarketplaceSubscription",
      "Effect": "Allow",
      "Action": [
        "aws-marketplace:ViewSubscriptions",
        "aws-marketplace:Subscribe"
      ],
      "Resource": "*",
      "Condition": {
        "StringEquals": {
          "aws:CalledViaLast": "bedrock.amazonaws.com"
        }
      }
    }
  ]
}
```

For more restrictive permissions, you can limit the Resource to specific inference profile ARNs.

`bedrock:GetInferenceProfile` lets Claude Code resolve an [application inference profile ARN](#map-each-model-version-to-an-inference-profile) to its backing foundation model, which is used to select the correct request shape for that model.

If the token is missing this permission, Claude Code recovers automatically by retrying once with the alternate shape, so requests still succeed but each new model adds an extra round-trip. Granting the permission avoids the retry. This applies most often to `AWS_BEARER_TOKEN_BEDROCK` deployments, where the token's policy is typically narrower than a full IAM role.

For details, see [Amazon Bedrock IAM documentation](https://docs.aws.amazon.com/bedrock/latest/userguide/security-iam.html).

> [!NOTE]
>
> Create a dedicated AWS account for Claude Code to simplify cost tracking and access control.

## 1M token context window

These models run with the [1M token context window](https://platform.claude.com/docs/en/build-with-claude/context-windows#context-window-sizes-by-model) by default on Amazon Bedrock, on both the Invoke API and the [Mantle endpoint](#use-the-mantle-endpoint), with no `[1m]` suffix needed:

* Fable models
* Sonnet 5 and later
* Opus 4.7 and later

Haiku 5.5 also runs with the 1M window by default on the Invoke API. An application inference profile ARN gets the 1M window when a [`modelOverrides`](#map-each-model-version-to-an-inference-profile) entry maps its model to it. To keep a 200K window instead, set [`CLAUDE_CODE_DISABLE_1M_CONTEXT=1`](/docs/en/model-config#turn-off-1m-context).

Opus 4.6 and Sonnet 4.6 on the Invoke API reach the 1M window when you select their `[1m]` variant. The [setup wizard](#sign-in-with-bedrock) offers a 1M context option when it pins either model. To enable it for a manually pinned model instead, append `[1m]` to the model ID. See [Pin models for third-party deployments](/docs/en/model-config#pin-models-for-third-party-deployments) for details, including how to use the 1M window without changing the pin.

Before v2.1.287, the Fable models and Opus 4.7 and later ran with a 200K window by default on the Invoke API and reached the 1M window there through a `[1m]` suffix.

## Service tiers

[Amazon Bedrock service tiers](https://docs.aws.amazon.com/bedrock/latest/userguide/service-tiers-inference.html) let you trade off cost against latency. Set `ANTHROPIC_BEDROCK_SERVICE_TIER` to `default`, `flex`, or `priority`:

> [tab] Bash or Zsh
>
> ```bash theme={null}
> export ANTHROPIC_BEDROCK_SERVICE_TIER=priority
> ```

> [tab] PowerShell
>
> ```powershell theme={null}
> $env:ANTHROPIC_BEDROCK_SERVICE_TIER = "priority"
> ```

Claude Code sends this as the `X-Amzn-Bedrock-Service-Tier` header on every [Invoke API](https://docs.aws.amazon.com/bedrock/latest/APIReference/API_runtime_InvokeModelWithResponseStream.html) request from a session that has the variable, except its [model access checks](#startup-model-checks). Setting it has no effect on requests to the [Mantle endpoint](#use-the-mantle-endpoint) or through a [Claude apps gateway](/docs/en/claude-apps-gateway). Tier availability varies by model and region.

To cover [background sessions](/docs/en/agent-view#settings-and-provider) you start from a terminal, set `ANTHROPIC_BEDROCK_SERVICE_TIER` in the [`env`](/docs/en/settings-reference#env) block of your settings. Those sessions get the value you export only when the shell that started the [supervisor](/docs/en/agent-view#the-supervisor-process) exported it.

## AWS Guardrails

[Amazon Bedrock Guardrails](https://docs.aws.amazon.com/bedrock/latest/userguide/guardrails.html) let you implement content filtering for Claude Code. Create a Guardrail in the [Amazon Bedrock console](https://console.aws.amazon.com/bedrock/) and publish a version. Enable Cross-Region inference on your Guardrail if you're using cross-region inference profiles.

To apply the Guardrail through a [Claude apps gateway](/docs/en/claude-apps-gateway), follow [Apply an Amazon Bedrock guardrail](/docs/en/claude-apps-gateway-config#apply-an-amazon-bedrock-guardrail).

Without a Claude apps gateway, add the Guardrail headers to your [settings file](/docs/en/settings):

```json theme={null}
{
  "env": {
    "ANTHROPIC_CUSTOM_HEADERS": "X-Amzn-Bedrock-GuardrailIdentifier: your-guardrail-id\nX-Amzn-Bedrock-GuardrailVersion: 1"
  }
}
```

When the guardrail blocks a response partway through, the text streamed so far stays and the reply ends with the message configured on the guardrail for blocked responses.

## Use the Mantle endpoint

Mantle is an Amazon Bedrock endpoint that serves Claude models through the native Anthropic API shape rather than the Amazon Bedrock Invoke API. It uses the same [AWS credentials](#2-configure-aws-credentials) and [`awsAuthRefresh` configuration](#advanced-credential-configuration).

Mantle has its own IAM actions under the `bedrock-mantle:` prefix, so the `bedrock:` actions in [IAM configuration](#iam-configuration) don't cover it. Grant your IAM identity `bedrock-mantle:CreateInference` for inference and `bedrock-mantle:CountTokens` for token counting. See [Making inference requests](https://docs.aws.amazon.com/bedrock/latest/userguide/inference.html) and [Counting tokens](https://docs.aws.amazon.com/bedrock/latest/userguide/count-tokens.html) in the AWS documentation, and the [service authorization reference](https://docs.aws.amazon.com/service-authorization/latest/reference/list_amazonbedrockpoweredbyawsmantle.html) for every Mantle action.

### Enable Mantle

With AWS credentials already configured, set `CLAUDE_CODE_USE_MANTLE` and your AWS region:

> [tab] Bash or Zsh
>
> ```bash theme={null}
> export CLAUDE_CODE_USE_MANTLE=1
> export AWS_REGION=us-east-1
> ```

> [tab] PowerShell
>
> ```powershell theme={null}
> $env:CLAUDE_CODE_USE_MANTLE = "1"
> $env:AWS_REGION = "us-east-1"
> ```

Claude Code constructs the endpoint URL from the AWS region, resolved with the same precedence as [Amazon Bedrock above](#3-configure-claude-code). To override the URL for a custom endpoint or gateway, set `ANTHROPIC_BEDROCK_MANTLE_BASE_URL`.

Run `/status` inside Claude Code to confirm. The provider line shows `Amazon Bedrock (Mantle)` when Mantle is active.

### Select a Mantle model

Mantle uses model IDs prefixed with `anthropic.` and without a version suffix, for example `anthropic.claude-sonnet-5` or `anthropic.claude-haiku-4-5`. The models available to your account depend on what your organization has been granted. For each model's ID and access requirements, see [Supported models](https://platform.claude.com/docs/en/build-with-claude/claude-in-amazon-bedrock#supported-models) in the API docs.

Set the model with the `--model` flag or with `/model` inside Claude Code:

```bash theme={null}
claude --model anthropic.claude-haiku-4-5
```

### Run Mantle alongside the Invoke API

The models available to you on Mantle may not include every model you use today. If you connect without a gateway, set both `CLAUDE_CODE_USE_BEDROCK` and `CLAUDE_CODE_USE_MANTLE` to call Mantle and the Invoke API from the same session. Model IDs that match the Mantle format are routed to Mantle, and all other model IDs go to the Amazon Bedrock Invoke API.

> [tab] Bash or Zsh
>
> ```bash theme={null}
> export CLAUDE_CODE_USE_BEDROCK=1
> export CLAUDE_CODE_USE_MANTLE=1
> ```

> [tab] PowerShell
>
> ```powershell theme={null}
> $env:CLAUDE_CODE_USE_BEDROCK = "1"
> $env:CLAUDE_CODE_USE_MANTLE = "1"
> ```

To surface a Mantle model in the `/model` picker, list its ID in `availableModels` in your [settings file](/docs/en/settings). This setting also restricts the picker to the listed entries. Listing `anthropic.claude-haiku-4-5` removes the bare `haiku` alias from the picker, so also list version prefixes or full IDs for the versions you want to keep selectable. The Mantle ID and the `haiku` alias resolve to the same model family, so the merge keeps only the more specific entry. See [Merge behavior](/docs/en/model-config#merge-behavior):

```json theme={null}
{
  "availableModels": ["opus", "sonnet", "claude-haiku-4-5", "anthropic.claude-haiku-4-5"]
}
```

Entries with the `anthropic.` prefix are added as custom picker options, and the ones that match the Mantle format are routed to Mantle. Replace `anthropic.claude-haiku-4-5` with the model ID your account has been granted. See [Restrict model selection](/docs/en/model-config#restrict-model-selection) for how `availableModels` interacts with other model settings.

When both providers are active, `/status` shows `Amazon Bedrock + Amazon Bedrock (Mantle)`.

### Route Mantle through a gateway

If your organization routes model traffic through a centralized [LLM gateway](/docs/en/llm-gateway) that injects AWS credentials server-side, disable client-side authentication so Claude Code sends requests without SigV4 signatures or `x-api-key` headers:

> [tab] Bash or Zsh
>
> ```bash theme={null}
> export CLAUDE_CODE_USE_MANTLE=1
> export CLAUDE_CODE_SKIP_MANTLE_AUTH=1
> export ANTHROPIC_BEDROCK_MANTLE_BASE_URL=https://your-gateway.example.com
> ```

> [tab] PowerShell
>
> ```powershell theme={null}
> $env:CLAUDE_CODE_USE_MANTLE = "1"
> $env:CLAUDE_CODE_SKIP_MANTLE_AUTH = "1"
> $env:ANTHROPIC_BEDROCK_MANTLE_BASE_URL = "https://your-gateway.example.com"
> ```

## Auto mode checks

In [auto mode](/docs/en/permission-modes#enable-auto-mode-on-bedrock-agent-platform-or-foundry), Claude Code asks Amazon Bedrock by default to check Claude's actions before they run. For what happens in a session without the checks, see [Server-side classifier review](/docs/en/permission-modes#server-side-classifier-review).

To confirm the checks are running for the main conversation, use the test that matches how you connect:

* **Directly**: on Claude Code v2.1.319 or later, send a prompt in auto mode on a [supported model](/docs/en/permission-modes#enable-auto-mode-on-bedrock-agent-platform-or-foundry) and wait for the reply. Then run `/status` and look for `Enabled` in the **Auto mode server** row.
* **Through a gateway or proxy**: follow [Debug auto mode checks](/docs/en/llm-gateway-protocol#debug-auto-mode-checks).

### Auto mode checks for subagents

In auto mode, Claude Code doesn't ask Amazon Bedrock to check subagents on Sonnet 4.5, Opus 4.1, or older models. To get the checks for a subagent, [set its `model` field](/docs/en/sub-agents#choose-a-model) to the full ID of a newer model, such as Sonnet 5.

Checks for subagents on Haiku 4.5 and Opus 4.5 require Claude Code v2.1.341 or later.

## Troubleshooting

### Authentication loop with SSO and corporate proxies

If browser sign-in tabs keep opening when you use AWS SSO, remove the `awsAuthRefresh` setting from your [settings file](/docs/en/settings). Before you start Claude Code, run `aws sso login --profile=your-profile-name` in your shell with the name of your AWS profile.

The loop can occur when corporate VPNs or TLS inspection proxies interrupt the SSO browser flow. When a later request finds the credentials still expired, Claude Code re-runs `awsAuthRefresh`, which opens another tab.

### Certificate errors behind a TLS-inspecting proxy

Claude Code applies your [CA certificate store](/docs/en/network-config#ca-certificate-store) configuration to its requests to AWS, including:

* Model discovery
* Token counting
* The STS and SSO role-credential calls that resolve your AWS credentials
* The [setup wizard](#sign-in-with-bedrock)'s credential verification and model checks

For these requests, a corporate root certificate in your OS trust store or `NODE_EXTRA_CA_CERTS` bundle needs no Amazon Bedrock-specific setup.

Before v2.1.260, Claude Code applied your CA configuration to these requests only when they went through a configured proxy, and on a direct connection they trusted only the runtime's default certificate store.

Before v2.1.261, the credential lookup behind the setup wizard's model checks with the **Use credentials already in my environment** option still trusted only the runtime's default certificate store. Behind a TLS-inspecting proxy whose root certificate is only in the OS store, the affected requests failed with `unable to get local issuer certificate`, or the wizard showed models as `unreachable`, while inference requests succeeded. Update to v2.1.261 or later.

### Region issues

If you encounter region issues:

* Check model availability: `aws bedrock list-inference-profiles --region your-region`
* Set `AWS_REGION` to a supported region, such as `us-east-1`
* Consider using inference profiles for cross-region access

If you receive an error "on-demand throughput isn't supported":

* Specify the model as an [inference profile](https://docs.aws.amazon.com/bedrock/latest/userguide/inference-profiles-support.html) ID

### The provided model identifier is invalid

`The provided model identifier is invalid` means Amazon Bedrock doesn't recognize the model ID in your region.

The error shows the invalid ID in parentheses:

```text theme={null}
API Error (us.anthropic.claude-sonnet-4-6): 400 The provided model identifier is invalid. Try /model to switch to us.anthropic.claude-sonnet-4-5-20250929-v1:0.
```

To switch to a model ID that your region offers, follow these steps:

1. In your shell, list the IDs your region offers with `aws bedrock list-inference-profiles --region your-region`. The command needs the [`bedrock:ListInferenceProfiles` permission](#iam-configuration).
2. Replace the invalid ID with one from the list, either [where you set the model](/docs/en/model-config#setting-your-model) or in your [pinned model variables](#4-pin-model-versions).

### Streaming errors behind a gateway or proxy

Amazon Bedrock streams `InvokeModelWithResponseStream` responses in a binary event-stream format with the header `Content-Type: application/vnd.amazon.eventstream`. A gateway or proxy between Claude Code and Amazon Bedrock must forward the response body and its headers, including `Content-Type`, as Amazon Bedrock sent them.

If the gateway rewrites `Content-Type` to another value, Claude Code rejects the response with an error that begins `Bedrock streaming response has content-type`, naming the value it received. The common rewrite is `text/event-stream`, from an integration that re-emits the stream as server-sent events. For the `CLAUDE_CODE_DISABLE_BEDROCK_CONTENT_TYPE_GUARD` variable that the error message names, see [Bedrock streaming response has an unexpected content-type](/docs/en/errors#bedrock-streaming-response-has-an-unexpected-content-type).

If the gateway drops or blanks the header instead, Claude Code assumes the body is Amazon Bedrock's event stream and decodes it, so a body the gateway passed through unmodified keeps streaming.

If a gateway that drops the header also re-emits the stream as server-sent events, Claude Code can't decode the body and falls back to a slower non-streaming path on every turn: each response appears only once it is complete instead of streaming in. In that case, set [`CLAUDE_CODE_DISABLE_BEDROCK_CONTENT_TYPE_DEFAULT=1`](/docs/en/env-vars) so Claude Code reads the body as server-sent events instead.

To fix the error or the fallback, configure the gateway to forward the `InvokeModelWithResponseStream` response body and its `Content-Type` header unmodified.

A gateway that converts the stream to server-sent events is no longer serving the Amazon Bedrock API. If it also accepts Anthropic Messages API requests, connect to it as an [LLM gateway](/docs/en/llm-gateway-connect) with `ANTHROPIC_BASE_URL` instead of `CLAUDE_CODE_USE_BEDROCK`.

### Zero token counts in /context

The `/context` command counts tokens for each tool group by sending the tool schemas to the Amazon Bedrock count-tokens API. On Claude Code versions before v2.1.196, Amazon Bedrock rejected that request because the schemas carried fields its count-tokens API doesn't accept, so every tool group showed 0 tokens.

Update to v2.1.196 or later.

### Mantle endpoint errors

If `/status` does not show `Amazon Bedrock (Mantle)` after you set `CLAUDE_CODE_USE_MANTLE`, the variable is not reaching the process. Confirm it is exported in the shell where you launched `claude`, or set it in the `env` block of your [settings file](/docs/en/settings).

To fix a `403` from the Mantle endpoint, check whether the error names an IAM action:

* If the error names a `bedrock-mantle:` action, grant your IAM identity that action.
* If the error names no action and your credentials are valid, your AWS account has not been granted access to the model you requested. Contact your AWS account team to request access.

A `400` that names the model ID means that model isn't served on Mantle. Mantle has its own model lineup separate from the standard Amazon Bedrock catalog, so inference profile IDs such as `us.anthropic.claude-sonnet-4-6` don't work.

To fix the `400`, check whether you connect through a gateway:

* **Without a gateway**: use a [Mantle-format ID](#select-a-mantle-model) that Mantle serves, or [run Mantle alongside the Invoke API](#run-mantle-alongside-the-invoke-api) to send IDs in other formats to that API.
* **Through a gateway**: ask its operator which model IDs to use.

## Additional resources

* [Amazon Bedrock documentation](https://docs.aws.amazon.com/bedrock/)
* [Amazon Bedrock pricing](https://aws.amazon.com/bedrock/pricing/)
* [Amazon Bedrock inference profiles](https://docs.aws.amazon.com/bedrock/latest/userguide/inference-profiles-support.html)
* [Amazon Bedrock token burndown and quotas](https://docs.aws.amazon.com/bedrock/latest/userguide/quotas-token-burndown.html)
* [Claude Code on Amazon Bedrock: Quick Setup Guide](https://builder.aws.com/content/2tXkZKrZzlrlu0KfH8gST5Dkppq/claude-code-on-amazon-bedrock-quick-setup-guide)
* [Claude Code Monitoring Implementation (Amazon Bedrock)](https://github.com/aws-solutions-library-samples/guidance-for-claude-code-with-amazon-bedrock/blob/main/assets/docs/MONITORING.md)