# Track team usage with analytics
Source: https://code.claude.com/docs/en/analytics

View Claude Code usage metrics, track adoption, and measure engineering velocity in the analytics dashboard.

Claude Code provides analytics dashboards to help organizations understand developer usage patterns, track contribution metrics, and measure how Claude Code impacts engineering velocity. Access the dashboard for your plan:

| Plan | Dashboard URL | Includes | Read more |
| - | - | - | - |
| Claude for Teams / Enterprise | [claude.ai/analytics/claude-code](https://claude.ai/analytics/claude-code) | Usage metrics, contribution metrics with GitHub integration, leaderboard, data export | [Details](#access-analytics-for-team-and-enterprise) |
| API (Claude Console) | [platform.claude.com/claude-code](https://platform.claude.com/claude-code) | Usage metrics, spend tracking, team insights | [Details](#access-analytics-for-api-customers) |

Code Review has its own dashboard. For review activity and spend, see [View usage](/docs/en/code-review-costs#view-usage).

## Access analytics for Team and Enterprise

Navigate to [claude.ai/analytics/claude-code](https://claude.ai/analytics/claude-code). Admins and Owners can view the dashboard.

The Team and Enterprise dashboard includes:

* **Usage metrics**: lines of code accepted, suggestion accept rate, daily active users and sessions
* **Contribution metrics**: PRs and lines of code shipped with Claude Code assistance, with [GitHub integration](#enable-contribution-metrics)
* **Leaderboard**: top contributors by pull requests or lines of code
* **Data export**: download contribution data as CSV for custom reporting

For per-user token counts and cost estimates, configure [OpenTelemetry export](/docs/en/monitoring-usage), or export the [spend report](https://support.claude.com/en/articles/12883420-view-usage-analytics-for-team-and-enterprise-plans) from your organization's analytics settings, which lists token usage and estimated usage-credit spend per user and per model.

### Enable contribution metrics

Contribution metrics are in public beta and available on Claude for Teams and Claude for Enterprise plans. Usage through the Claude Console API or third-party integrations is not included.

Contribution metrics cover repositories hosted on github.com. For repositories on [GitHub Enterprise Server](/docs/en/github-enterprise-server), the analytics dashboard shows usage metrics only.

> [!WARNING]
>
> Contribution metrics are not available for organizations with [Zero Data Retention](/docs/en/zero-data-retention) enabled or [customer-managed encryption keys](https://platform.claude.com/docs/en/manage-claude/cmek). The analytics dashboard will show usage metrics only.

To see PRs and lines of code shipped with Claude Code assistance, connect your GitHub organization. A GitHub admin installs the GitHub app, and an Owner configures the analytics settings:

**1. Install the GitHub app**

Install the Claude GitHub app on your organization's GitHub account at [github.com/apps/claude](https://github.com/apps/claude).

**2. Enable Claude Code analytics**

Go to [claude.ai/admin-settings/claude-code](https://claude.ai/admin-settings/claude-code) and enable the Claude Code analytics feature.

**3. Enable GitHub analytics**

On the same page, enable the "GitHub analytics" toggle.

**4. Authenticate with GitHub**

Complete the GitHub authentication flow and select which GitHub organizations to include in the analysis. If your GitHub organization isn't listed, ask one of its owners to [link it to your Claude organization](/docs/en/admin-setup#connected-github-accounts).

Data typically appears within 24 hours after enabling, with daily updates. If you see a "Data processing in progress" message, check back in a few days. If data still doesn't appear, ask a GitHub admin to confirm that the Claude GitHub app is installed.

### Review summary metrics

The dashboard displays these summary metrics:

* **PRs with Claude Code**: merged pull requests that contain at least one line of code written with Claude Code. One card shows the count, and one shows the share of all merged PRs
* **LOC with Claude Code**: total lines of code (LOC) across all merged PRs that were written with Claude Code assistance. Only "effective lines" are counted: lines with more than 3 characters after normalization.
* **Suggestion accept rate**: percentage of Edit, Write, and NotebookEdit permission decisions that were approvals, including approvals by a permission mode, rule, or hook.
* **Lines of code accepted**: total lines of code that Claude Code's Edit and Write tools added or removed in accepted edits. This excludes rejected suggestions, and lines deleted later don't reduce the total.

### Explore the charts

With [contribution metrics](#enable-contribution-metrics) enabled, the dashboard includes these charts:

* **Total PRs per user**: PRs merged per day divided by daily active users
* **PRs with Claude Code**: each day's merged PRs with Claude Code compared to **All PRs**
* **Leaderboard**: the top 10 users by **All PRs** count, with the percentage of each user's PRs made with Claude Code

To count lines of code in place of PRs, select the **Lines of code** view on the **PRs with Claude Code** or **Leaderboard** chart.

To download contribution data for all users as a CSV file, click the **Export all users** button on the **Leaderboard** chart.

### PR attribution

When contribution metrics are enabled, Claude Code analyzes pull requests merged into any branch to find code written with Claude Code. It matches each PR's added lines against Claude Code sessions that edited the same files.

Matching rules include:

* **Time window**: only sessions from 21 days before to 2 days after the PR merge date count toward that PR
* **Normalization**: lines still match if they differ only in extra whitespace, quote style, or letter case
* **Rewritten code**: a line that developers rewrote by more than 20% isn't attributed to Claude Code

#### Excluded files

Claude Code doesn't analyze files whose name or path looks auto-generated, such as:

* Lock files: package-lock.json, yarn.lock, Cargo.lock, and similar
* Generated code: Protobuf outputs, build artifacts, minified files
* Build directories: dist/, build/, node_modules/, target/
* Test fixtures: snapshots, cassettes, mock data

### Access data programmatically

On the Enterprise plan, the [Claude Enterprise Analytics API](https://platform.claude.com/docs/en/api/admin/analytics) returns per-user engagement, usage, and cost reports for your organization across Claude surfaces, including Claude Code. In [**Organization settings > API**](https://claude.ai/admin-settings/api-access), a Primary Owner turns on the **Analytics API** toggle and creates a key with the `read:analytics` scope. The API isn't available on the Teams plan.

## Access analytics for API customers

API customers using the Claude Console can access analytics at [platform.claude.com/claude-code](https://platform.claude.com/claude-code). The Developer, Billing, Admin, Owner, and Primary Owner roles can open the dashboard. To pull daily per-user metrics programmatically, use the [Claude Code Analytics API](https://platform.claude.com/docs/en/build-with-claude/claude-code-analytics-api) with an Admin API key.

The Console dashboard displays these usage and spend metrics:

* **Lines of code accepted**: total lines of code that Claude Code's Edit and Write tools added or removed in accepted edits. This excludes rejected suggestions, and lines deleted later don't reduce the total.
* **Suggestion accept rate**: percentage of Edit, Write, and NotebookEdit permission decisions that were approvals, including approvals by a permission mode, rule, or hook.
* **Active users** and **Sessions**: daily counts of active users and Claude Code sessions.
* **Spend**: daily API costs in dollars.

### View team insights

The team insights table shows these per-user columns for the date range you select at the top of the dashboard, by default the last 30 days:

* **Members**: users and API keys with reported Claude Code usage in that range. API key users display by key name, and OAuth users by email address.
* **Spend**: per-user total API costs.
* **Lines accepted**: per-user total of lines that the Edit and Write tools added or removed in accepted edits.

> [!NOTE]
>
> Spend figures in the Console dashboard are estimates for analytics purposes. For actual costs, refer to the [Cost page](https://platform.claude.com/cost).

### Troubleshoot an empty Console dashboard

If the team insights table shows "No team members found" or the Claude Code Analytics API returns no records, the **Allow Claude Code metrics logging** setting may be off. An Admin or Owner needs to check it on the Console page titled [**Data privacy** or **Data controls**](https://platform.claude.com/data-controls/privacy).

> [!WARNING]
>
> If your organization uses Zero Data Retention, check [how metrics logging affects it](https://platform.claude.com/docs/en/manage-claude/api-and-data-retention#what-zdr-covers) before you turn on this setting.

Turn on the setting if it's off, and allow two days for Claude Code to start reporting usage.

If the setting is on and you see no data, look for these telemetry opt-out variables in your [managed settings](/docs/en/managed-settings#turn-telemetry-off-for-your-organization), and have your developers check their [environment and settings files](/docs/en/env-vars):

* `DISABLE_TELEMETRY`
* `DO_NOT_TRACK`
* `CLAUDE_CODE_DISABLE_NONESSENTIAL_TRAFFIC`

Opting out stops a session from reporting usage. If you find one of these variables and want those sessions to report usage, unset it.

## Related resources

* [Monitoring with OpenTelemetry](/docs/en/monitoring-usage): export real-time metrics and events to your observability stack
* [Manage costs effectively](/docs/en/costs): set spend limits and optimize token usage