# Authentication
Source: https://code.claude.com/docs/en/authentication

Log in to Claude Code and configure authentication for individuals, teams, and organizations.

Claude Code supports multiple authentication methods depending on your setup. Individual users can log in with a claude.ai account, while teams can use Claude for Teams or Enterprise, the Claude Console, or a cloud provider like Amazon Bedrock, Google Cloud's Agent Platform, or Microsoft Foundry.

## Log in to Claude Code

After [installing Claude Code](/docs/en/setup#install-claude-code), run `claude` in your terminal. Claude Code opens a browser window for you to log in on first launch, except in cases such as these, where it can skip the login prompt:

* **API key**: you've set the `ANTHROPIC_API_KEY` environment variable and you approve the key when Claude Code asks whether to use it
* **Earlier sign-in**: you ran [`claude auth login`](/docs/en/cli-reference#cli-commands) in your shell before your first session, or you rebuilt a dev container that keeps your credentials in a [volume](/docs/en/devcontainer#persist-authentication-and-settings-across-rebuilds). If you see the login prompt anyway, [check what can cause it](#login-prompt-still-appears-after-an-earlier-sign-in).

If the browser doesn't open automatically, press `c` to copy the login URL to your clipboard, then paste it into your browser.

If your browser shows a login code instead of redirecting back after you sign in, paste it into the terminal at the `Paste code here if prompted` prompt.

When login completes, the terminal shows `Login successful` and prompts you to press `Enter` to continue.

You can authenticate with any of these account types:

* **Claude Pro, Max, or Ultra subscription**: log in with your claude.ai account. Subscribe at [claude.com/pricing](https://claude.com/pricing?utm_source=claude_code\&utm_medium=docs\&utm_content=authentication_pro_max).
* **Claude for Teams or Enterprise**: log in with the claude.ai account your team admin invited you to.
* **Claude Console**: log in with your [Console credentials](#claude-console-authentication). You can sign in with or without [creating an API key](#sign-in-without-an-api-key).
* **Cloud providers**: if you use [Amazon Bedrock](/docs/en/amazon-bedrock), [Google Cloud's Agent Platform](/docs/en/google-vertex-ai), or [Microsoft Foundry](/docs/en/microsoft-foundry), set the required environment variables before running `claude`. You can also select **3rd-party platform** at the login prompt, which launches an interactive setup wizard for Bedrock and Agent Platform.
* **Cloud gateway**: if your organization runs a self-hosted [Claude apps gateway](/docs/en/claude-apps-gateway), sign in with corporate SSO through `/login` or [from VS Code](/docs/en/vs-code#sign-in-to-a-claude-apps-gateway).
* **Enterprise Admin Console**: if an Owner [turned on this sign-in](https://claude.com/docs/third-party/claude-desktop/admin-console-claude-code#turn-on-sign-in-from-claude-code) for your organization's provider or gateway, run `claude auth login` in your shell and select your organization in the browser. To confirm, look for `Signed in to the organization` in the terminal. For the Claude Code version you need, see [Before you start](https://claude.com/docs/third-party/claude-desktop/admin-console-claude-code#before-you-start).

Admins can direct which login method developers use and require claude.ai logins to belong to a specific organization; see [Restrict login to your organization](#restrict-login-to-your-organization).

To log out and re-authenticate, type `/logout` at the Claude Code prompt. Logging out also resets your first-launch setup state, so the next time you run `claude` it walks you through login and setup again.

If you're having trouble logging in, see [authentication troubleshooting](/docs/en/troubleshoot-install#login-and-authentication).

### Login prompt still appears after an earlier sign-in

If you signed in earlier and first-launch setup shows the login prompt instead of [skipping it](#log-in-to-claude-code), check for causes such as these:

* **Expired sign-in**: your earlier sign-in expired and Claude Code can't refresh it. Log in again at the prompt.
* **Login restricted to an organization**: an administrator set [`forceLoginOrgUUID`](/docs/en/settings-reference#forceloginorguuid) in managed settings to [require logins from specific organizations](#restrict-login-to-your-organization). The prompt appears whether or not your account belongs to one of them. Log in with an account in a required organization. If you don't have one, ask your administrator to add you.
* **Required login method**: your sign-in isn't the kind that [`forceLoginMethod`](/docs/en/settings-reference#forceloginmethod) in a settings file requires. With `"claudeai"`, an API key from an earlier Claude Console login doesn't count as an existing sign-in. With `"console"`, a claude.ai account doesn't. Log in with the kind of account that setting names.
* **Older version**: before v2.1.290, the prompt appeared during setup whether or not you were signed in. [Update Claude Code](/docs/en/setup#update-claude-code) to skip it.

### Log in with multiple accounts

To stay signed in to multiple accounts at once, such as work and personal accounts, give each account its own configuration directory. When you start `claude`, set the [`CLAUDE_CONFIG_DIR`](/docs/en/env-vars#variables) environment variable to the directory for the account you want to use. Each directory has its own settings, session history, and claude.ai login or API key. For example, in Bash or Zsh, add this alias to `~/.bashrc` or `~/.zshrc` so that `claude-work` uses your work account while `claude` keeps your personal one:

```bash theme={null}
alias claude-work='CLAUDE_CONFIG_DIR=~/.claude-work claude'
```

After you open a new terminal and run `claude-work` for the first time, Claude Code walks you through login and setup for the new directory. Separate directories don't keep two Claude Console sign-ins [without an API key](#sign-in-without-an-api-key) apart, because Claude Code stores that kind of sign-in outside the configuration directory.

## Set up team authentication

For teams and organizations, you can configure Claude Code access in one of these ways:

* [Claude for Teams or Enterprise](#claude-for-teams-or-enterprise), recommended for most teams
* [Claude Console](#claude-console-authentication)
* [Claude apps gateway](/docs/en/claude-apps-gateway), a self-hosted gateway that signs developers in with your IdP and routes inference to the cloud provider you configure
* [Amazon Bedrock](/docs/en/amazon-bedrock)
* [Google Cloud's Agent Platform](/docs/en/google-vertex-ai)
* [Microsoft Foundry](/docs/en/microsoft-foundry)

### Claude for Teams or Enterprise

[Claude for Teams](https://claude.com/pricing?utm_source=claude_code\&utm_medium=docs\&utm_content=authentication_teams#team-&-enterprise) and [Claude for Enterprise](https://anthropic.com/contact-sales?utm_source=claude_code\&utm_medium=docs\&utm_content=authentication_enterprise) provide the best experience for organizations using Claude Code. Team members get access to both Claude Code and Claude on the web with centralized billing and team management.

* **Claude for Teams**: self-service plan with collaboration features, admin tools, SSO, billing management, and [server-managed settings](/docs/en/server-managed-settings) for organization-wide Claude Code configuration. Best for smaller teams.
* **Claude for Enterprise**: adds domain capture, role-based permissions, and the compliance API. Best for larger organizations with security and compliance requirements.

**1. Subscribe**

Subscribe to [Claude for Teams](https://claude.com/pricing?utm_source=claude_code\&utm_medium=docs\&utm_content=authentication_teams_step#team-&-enterprise) or contact sales for [Claude for Enterprise](https://anthropic.com/contact-sales?utm_source=claude_code\&utm_medium=docs\&utm_content=authentication_enterprise_step).

**2. Invite team members**

Invite team members from the admin dashboard.

**3. Install and log in**

Team members install Claude Code and log in with their claude.ai accounts.

### Claude Console authentication

For organizations that prefer API-based billing, you can set up access through the Claude Console.

**1. Create or use a Console account**

Use your existing Claude Console account or create a new one.

**2. Add users**

You can add users through either method:

* Bulk invite users from the Console's Members page at [platform.claude.com/settings/members](https://platform.claude.com/settings/members): click **Invite to organization**
* [Set up SSO](https://support.claude.com/en/articles/13132885-setting-up-single-sign-on-sso)

**3. Assign roles**

When inviting users, assign one of:

* **Claude Code** role: users can only create Claude Code API keys
* **Developer** role: users can create any kind of API key

**4. Users complete setup**

Each invited user needs to:

* Accept the Console invite
* [Check system requirements](/docs/en/setup#system-requirements)
* [Install Claude Code](/docs/en/setup#install-claude-code)
* Log in with Console account credentials

#### Sign in without an API key

You can sign in to your Console account without creating an API key, even when your organization doesn't let developers create them. Choose the Anthropic Console account at the `/login` prompt and Claude Code asks how you want to sign in. Requires Claude Code v2.1.242 or later. Both routes sign you in to Console in the browser and differ in what Claude Code stores afterwards:

* **Sign in with your Console account**, labeled `(recommended)`: Claude Code keeps the OAuth token from that sign-in and stores it as an [Anthropic profile](#anthropic-profiles-and-federation-credentials). It creates no API key
* **Create an API key**, labeled `(legacy)`: Claude Code creates a Console API key for you and stores it with your other credentials

Claude Code refreshes the profile's OAuth token automatically until the sign-in itself ends. After that, requests fail with an [expired profile login error](/docs/en/errors#anthropic-profile-login-expired) until you sign in again.

You won't see the keyless option in these cases:

* You run against a cloud provider, such as [Amazon Bedrock, Google Cloud's Agent Platform, or Microsoft Foundry](/docs/en/third-party-integrations) or [Claude Platform on AWS](/docs/en/claude-platform-on-aws)
* Any settings file sets [`forceLoginOrgUUID`](#restrict-login-to-your-organization), or sets `forceLoginMethod` to `"claudeai"`
* You sign in from the terminal, the `forceLoginMethod` setting is `"console"`, and no settings file sets `forceLoginOrgUUID`, until you retry from the error screen after a failed sign-in
* A managed settings source on your machine, such as the managed settings file, an MDM profile, or the cached server-managed settings, exists but Claude Code [can't read it](/docs/en/managed-settings#invalid-entries-in-managed-settings) and no other managed source supplies a policy

If your organization [turned off sign-ins without an API key](#turn-off-sign-ins-without-an-api-key), choose **Create an API key** at the `/login` prompt.

Unset `ANTHROPIC_API_KEY` before you sign in without a key.

After you sign in without a key, you have a profile instead of a stored API key:

* **Which profile it writes**: Claude Code writes the profile named by `ANTHROPIC_PROFILE`, or your active profile, or `default`. If that profile is a federation profile, Claude Code refuses the sign-in instead of overwriting it
* **What it signs you out of**: Claude Code signs you out of any claude.ai login stored on the machine
* **How to undo it**: run `/logout`, which removes and revokes the credential this sign-in wrote

Everything else about profiles applies to this sign-in, including where it ranks against your other credentials, the `Profile` row you get in `/status`, and the features that need a claude.ai login. See [Anthropic profiles and federation credentials](#anthropic-profiles-and-federation-credentials).

#### Turn off sign-ins without an API key

You can make developers use an API key when they sign in to Claude Code with Console. On your Claude Console organization's [Security](https://platform.claude.com/settings/security) page, turn off **Allow signing in to apps without an API key**. You need the [Admin role](https://platform.claude.com/docs/en/manage-claude/admin-api#organization-roles-and-permissions) in that organization.

Before you turn it off, prepare the developers that it affects:

* **Developers who sign in to Claude Code with Console**: on the Security page, check that the **Allow creating new API keys** setting is on. Give each developer a [role that can create API keys](#claude-console-authentication). Developers need both to keep signing in to your Console organization.
* **Users of other apps**: they won't be able to use [`ant auth login`](https://platform.claude.com/docs/en/cli-sdks-libraries/cli/authentication) or sign in to Claude Desktop with a Console account. Have them [use an API key with `ant`](https://platform.claude.com/docs/en/cli-sdks-libraries/cli/authentication#api-key) and [set up Claude Desktop with an API key](https://claude.com/docs/third-party/claude-desktop/claude-api).

After you turn it off:

* **New sign-ins**: developers choose **Create an API key** at the `/login` prompt, or the option that creates an API key in VS Code. If they choose **Sign in with your Console account** instead, the sign-in fails. They may see `This organization doesn't allow signing in without an API key. Use an API key, or ask an admin.`
* **Existing sign-ins [without an API key](#sign-in-without-an-api-key)**: most end within eight hours, but some last longer. To move a developer to an API key sooner, have them log out with `/logout`, or with `ant auth logout` if `ant auth login` created the sign-in. Then they run `/login` and choose **Create an API key**.

#### Stop offering the keyless sign-in on managed machines

To stop Claude Code offering the [keyless sign-in](#sign-in-without-an-api-key), use your device management tooling to deploy [`forceLoginOrgUUID`](/docs/en/settings-reference#forceloginorguuid) in [managed settings](/docs/en/managed-settings) to each developer's machine. Set it to your [Console organization ID](https://platform.claude.com/settings/organization). Before you deploy it, make sure each developer has a [role that can create API keys](#claude-console-authentication). Once you deploy it, a developer without that role can't sign in to Console at `/login`.

With only `forceLoginMethod` set to `"console"`, developers can retry a failed sign-in and choose the keyless option. Once `forceLoginOrgUUID` is deployed, the login screen drops that option, but developers can still use an [Anthropic profile](#anthropic-profiles-and-federation-credentials) they have or create with [`ant auth login`](https://platform.claude.com/docs/en/cli-sdks-libraries/cli/authentication). After you deploy it, handle these credentials and logins on each machine:

* **Keyless sign-ins**: to move a developer to an API key, have them log out and then log in to Console again, which creates the key. For a keyless sign-in, they run `claude auth logout` in their shell. For an `ant auth login` profile, they run `ant auth logout`. Claude Code refuses the session if a profile and an API key are both on the machine, so they log out first.
* **Environment and helper credentials**: Claude Code refuses sessions that authenticate with `ANTHROPIC_API_KEY`, `ANTHROPIC_AUTH_TOKEN`, or `apiKeyHelper`, even when managed settings supply them. Remove those credentials, then have developers run `/login` to create a saved API key.
* **claude.ai logins**: Claude Code [refuses a login](#restrict-login-to-your-organization) to an organization you haven't listed, including one already in use on the machine. To keep one, add it to a `forceLoginOrgUUID` array.

### Cloud provider authentication

To set up a team on [Amazon Bedrock](/docs/en/amazon-bedrock), [Google Cloud's Agent Platform](/docs/en/google-vertex-ai), or [Microsoft Foundry](/docs/en/microsoft-foundry), follow that provider's setup page. Then give your users the [environment variables](/docs/en/env-vars#variables) and instructions for generating cloud credentials, and have them [install Claude Code](/docs/en/setup#install-claude-code).

### Restrict login to your organization

To require that developers' claude.ai logins belong to a specific Anthropic organization, set [`forceLoginMethod`](/docs/en/settings-reference#forceloginmethod) and [`forceLoginOrgUUID`](/docs/en/settings-reference#forceloginorguuid) in [managed settings](/docs/en/managed-settings). Set `forceLoginOrgUUID` to your organization ID, shown in [claude.ai admin settings](https://claude.ai/admin-settings/organization) for Claude for Teams or Enterprise organizations. Claude Code reports an error for a claude.ai login to any other organization and exits at startup if the claude.ai credential in use belongs to an organization that isn't listed.

If you set `forceLoginOrgUUID` to a single Console organization ID, Claude Code pre-selects that organization on the Claude Console sign-in page. Find the ID at [platform.claude.com/settings/organization](https://platform.claude.com/settings/organization).

> [!NOTE]
>
> At startup, Claude Code doesn't check which organization a saved Console credential belongs to. Don't rely on `forceLoginOrgUUID` to restrict the organization for Console logins. A developer already logged in to Console stays logged in after you deploy `forceLoginMethod` or `forceLoginOrgUUID`. However, a saved Console API key can be blocked on a machine that also requires the [gateway](/docs/en/claude-apps-gateway) sign-in or in a session that selects a cloud provider.

If you set `forceLoginOrgUUID` in any settings file, Claude Code stops offering the [keyless Console sign-in](#sign-in-without-an-api-key) in the sessions that file applies to. To direct developers to claude.ai sign-in instead, set `forceLoginMethod` to `"claudeai"`.

On Claude Code v2.1.212 or later, every login path listed here applies `forceLoginMethod`. On the terminal's interactive login screen, reached by `/login` or first-run onboarding, Claude Code pre-selects a `claudeai` or `console` method. Don't rely on either value to block other logins there.

The paths differ on `forceLoginOrgUUID`:

* **Terminal, [VS Code extension](/docs/en/vs-code), and Agent SDK logins**: verify `forceLoginOrgUUID` for claude.ai account logins
* **`claude setup-token` and `/install-github-app`**: enforce only `forceLoginMethod`, so they can mint a token in a different organization
* **[Gateway](/docs/en/claude-apps-gateway) sign-in**: selected by `forceLoginMethod: "gateway"` rather than restricted by it, and doesn't authenticate against an Anthropic organization, so `forceLoginOrgUUID` doesn't apply; use your gateway identity provider to restrict access

Deploy `forceLoginMethod` and `forceLoginOrgUUID` through your device management tooling. A developer receives [server-managed settings](/docs/en/server-managed-settings) only after authenticating into your organization, so you can't redirect a first login with those settings. If you also distribute server-managed settings from claude.ai, set both keys there too until every client runs v2.1.299 or later. For where to set the keys afterward, and which source's value applies, see [Which managed source supplies login keys](/docs/en/managed-settings#which-managed-source-supplies-login-keys).

In a [gateway](/docs/en/claude-apps-gateway) deployment, also keep `forceLoginMethod` and `forceLoginOrgUUID` out of the [settings the gateway serves](/docs/en/claude-apps-gateway-config#managed).

The keys also decide whether a session that doesn't use a login credential can start. See [`forceLoginOrgUUID`](/docs/en/settings-reference#forceloginorguuid) in the settings reference for the full behavior.

* **Sessions that authenticate with `ANTHROPIC_API_KEY`, `ANTHROPIC_AUTH_TOKEN`, or `apiKeyHelper`**: blocked at startup. Under `forceLoginOrgUUID`, organization membership can't be verified for an environment credential, and under `forceLoginMethod` the credential would stand in for the required sign-in
* **Cloud provider sessions such as Amazon Bedrock**: blocked only while an `ANTHROPIC_API_KEY`, `ANTHROPIC_AUTH_TOKEN`, or `apiKeyHelper` credential, or an API key saved by an earlier Claude Console login, is still present on the machine. Remove it and the session starts. These sessions authenticate against your cloud provider, whose access policies govern them
* **[Anthropic profile or federation credentials](#anthropic-profiles-and-federation-credentials)**: not blocked unless an `ANTHROPIC_API_KEY`, `ANTHROPIC_AUTH_TOKEN`, or `apiKeyHelper` credential, or an API key saved by an earlier Claude Console login, is also present on the machine. The keys don't check which organization the profile belongs to

### Restrict which API providers a machine may use

[`allowedProviders`](/docs/en/settings-reference#allowedproviders) in [managed settings](/docs/en/managed-settings) lists which services a managed machine may reach Claude through, such as the Anthropic API, Amazon Bedrock, or an LLM gateway. It complements `forceLoginMethod` and `forceLoginOrgUUID`, which govern which account a session uses when it talks to Anthropic. Requires Claude Code v2.1.285 or later.

```json managed-settings.json theme={null}
{
  "forceLoginMethod": "claudeai",
  "forceLoginOrgUUID": ["xxxxxxxx-xxxx-xxxx-xxxx-xxxxxxxxxxxx"],
  "allowedProviders": ["anthropic", "bedrock"]
}
```

With this file, a developer signed in to your claude.ai organization or configured for Amazon Bedrock starts normally. A session set up for any other provider is refused at startup, and a running session that switches to one is refused on its next request. [Managed settings don't allow this API provider](/docs/en/errors#managed-settings-dont-allow-this-api-provider) shows each message.

* **Allow an LLM gateway or proxy**: list `"customEndpoint"` and set the gateway's URL in the managed `env` block of the same source. The [settings reference](/docs/en/settings-reference#allowedproviders) lists every value and says which endpoint variables need a managed `env` pin.
* **Deploy on managed machines**: put the list in the managed source that carries the rest of your policy. The entry's [Scope note](/docs/en/settings-reference#allowedproviders) says how a server-managed list combines with it.
* **Server-managed settings only**: a list you set only in [server-managed settings](/docs/en/server-managed-settings) reaches only sessions that fetch your organization's settings, so treat it as a convenience for machines you can't reach with device management, not as enforcement. [Platform availability](/docs/en/server-managed-settings#platform-availability) lists which sessions fetch them.

## Credential management

Claude Code securely manages your authentication credentials:

* **Storage location**:
  * On macOS, credentials are stored in the encrypted macOS Keychain. When the Keychain rejects the write, such as when it's locked in an SSH session, Claude Code stores your login in `~/.claude/.credentials.json` with file mode `0600` instead, the same storage it uses on Linux. A Console login that creates an API key fails until the Keychain is writable. To move your login back into the Keychain, follow [the recovery steps](/docs/en/troubleshoot-install#not-logged-in-or-token-expired).
  * On Linux, credentials are stored in `~/.claude/.credentials.json` with file mode `0600`.
  * On Windows, credentials are stored in `%USERPROFILE%\.claude\.credentials.json` and inherit the access controls of your user profile directory, which restricts the file to your user account by default.
  * If you've set the `CLAUDE_CONFIG_DIR` environment variable, Claude Code keeps the `.credentials.json` file under that directory instead, including the file the macOS fallback writes, and keys the macOS Keychain entry to that directory too, so a session with a different `CLAUDE_CONFIG_DIR` reads a different entry.
  * Claude Code manages `.credentials.json` through `/login` and `/logout`. To route requests through a custom API endpoint, set the [`ANTHROPIC_BASE_URL`](/docs/en/env-vars) environment variable instead.
* **Supported authentication types**: claude.ai credentials, Claude API credentials, Microsoft Foundry Auth, Bedrock Auth, Vertex Auth, Anthropic profile and [Workload Identity Federation](https://platform.claude.com/docs/en/manage-claude/workload-identity-federation) credentials, and [Claude apps gateway](/docs/en/claude-apps-gateway) session tokens.
* **Custom credential scripts**: configure the [`apiKeyHelper`](/docs/en/settings-reference#apikeyhelper) setting to run a shell script that returns an API key.
* **Refresh intervals**: see [`apiKeyHelper`](/docs/en/settings-reference#apikeyhelper) for the cases in which Claude Code re-runs the helper.
* **Slow helper notice**: if `apiKeyHelper` takes longer than 10 seconds to return a key, Claude Code displays a warning notice in the prompt bar showing the elapsed time. If you see this notice regularly, check whether your credential script can be optimized.
* **Helper failures**: when the script exits with an error, times out, or prints nothing, requests fail with [`Your apiKeyHelper script is failing`](/docs/en/errors#your-apikeyhelper-script-is-failing) within three attempts.

`apiKeyHelper`, `ANTHROPIC_API_KEY`, and `ANTHROPIC_AUTH_TOKEN` apply to the CLI and the surfaces that wrap it, including the VS Code extension, the Agent SDK, and GitHub Actions. Claude Desktop and cloud sessions do not call `apiKeyHelper` or read these environment variables: they use OAuth, except desktop sessions running a [third-party inference configuration](/docs/en/llm-gateway-connect#desktop-app), which authenticate with that configuration's credential.

### Check when a stored login ends

To see when the claude.ai login you're using ends, run `claude auth status --text` in your shell. In Claude Code v2.1.318 or later, look for a line that starts with `Sign-in`:

```text theme={null}
Sign-in ends: between 2026-11-20 and 2026-11-23 (2026-11-23T17:04:11.000Z)
```

Before the earlier date, sign in again in the browser with `/login` or `claude auth login`. Using Claude Code doesn't extend the login. If the line says `any day now` or `may have ended`, sign in now. The line is absent for other credentials or when no date is known.

When the later date is under 10 days away, a `claude -p` run with text output prints `Warning: this sign-in` on stderr, so sign in again before the earlier date.

### Renew an expiring login

Starting on the earlier of your login's [two end dates](#check-when-a-stored-login-ends), Claude Code shows a warning with text such as `login expires in 3 days`.

Run `/login` to renew. The warning appears only when a claude.ai login is the active credential.

#### After the login expires

Once the stored login expires and can't be refreshed, run `/login` to sign in again. Until you sign in or [switch to Console billing](#switch-to-console-billing-after-your-login-expires), requests either fail or use another credential you saved:

* **No other credential**: model requests fail with [`Login reached its time limit` or `Login expired`](/docs/en/errors#login-expired).
* **Another credential**, such as an [`ant auth login` profile](#anthropic-profiles-and-federation-credentials): requests can use that credential instead, billed to its organization. On a Team or Enterprise plan, requests can fail with the same errors even with another credential saved.

You can check for an expired login before a request fails: [`/status`](/docs/en/commands) shows a `Login` row reading `Expired — log in again`.

[Renew your login](#renew-an-expiring-login) early if you run sessions unattended. If your claude.ai login expires, a [Remote Control](/docs/en/remote-control) session can stop working until you sign in again. A [background session in agent view](/docs/en/agent-view) stops making progress unless it can use another credential.

#### Switch to Console billing after your login expires

You can use Claude Console billing instead of signing in to claude.ai again. On a Team or Enterprise plan, ask your administrator first, because your organization may [restrict which credentials you use](#restrict-login-to-your-organization).

If you continue a conversation, its earlier messages go to your Console organization.

To switch to Console billing, set one of these environment variables in your terminal or CI job, then restart Claude Code there:

* **`ANTHROPIC_API_KEY`**: set it to a [Console key](https://platform.claude.com/settings/keys)
* **`ANTHROPIC_PROFILE`**: set it to a signed-in [profile](#anthropic-profiles-and-federation-credentials) such as `default`. If `/login` saved an [API key](#claude-console-authentication), Claude Code uses that key instead.

### Authentication precedence

When multiple credentials are present, Claude Code chooses one in this order. If your organization has you [sign in to its LLM gateway with your company account](/docs/en/llm-gateway-rollout#set-up-sign-in-with-company-accounts), that sign-in replaces items 2 through 7:

1. Cloud provider credentials, when `CLAUDE_CODE_USE_BEDROCK`, `CLAUDE_CODE_USE_VERTEX`, or `CLAUDE_CODE_USE_FOUNDRY` is set. See [third-party integrations](/docs/en/third-party-integrations) for setup.
2. `ANTHROPIC_AUTH_TOKEN` environment variable. Sent as the `Authorization: Bearer` header. Use this when routing through an [LLM gateway or proxy](/docs/en/llm-gateway) that authenticates with bearer tokens rather than Anthropic API keys.
3. `ANTHROPIC_API_KEY` environment variable. Sent as the `X-Api-Key` header. Use this for direct Anthropic API access with a key from the [Claude Console](https://platform.claude.com). In interactive mode, you are prompted once to approve or decline the key, and your choice is remembered. To change it later, use the "Use custom API key" toggle in `/config`. The toggle only appears while `ANTHROPIC_API_KEY` is set in your environment. In non-interactive mode (`-p`), the key is always used when present.
4. [`apiKeyHelper`](/docs/en/settings-reference#apikeyhelper) script output. Use this for dynamic or rotating credentials, such as short-lived tokens fetched from a vault.
5. `CLAUDE_CODE_OAUTH_TOKEN` environment variable. A long-lived OAuth token generated by [`claude setup-token`](#generate-a-long-lived-token). Use this for CI pipelines and scripts where browser login isn't available. If you run `/login` while the variable is set, Claude Code switches the current session to the new login. To keep that login in new sessions, remove the variable from your shell profile and from [settings files that can set it](/docs/en/settings-reference#variables-claude-code-ignores-in-env), such as your user settings.
6. Anthropic profile and federation credentials, the credentials that the `ant` CLI and Workload Identity Federation use. A profile that `ant auth login` wrote ranks here only when you name it in `ANTHROPIC_PROFILE`; otherwise it ranks below `/login`. See [Anthropic profiles and federation credentials](#anthropic-profiles-and-federation-credentials).
7. Subscription OAuth credentials from `/login`. This is the default for Claude Pro, Max, Ultra, Team, and Enterprise users.

While you're signed in to a [Claude apps gateway](/docs/en/claude-apps-gateway), model requests use the gateway token instead of the credentials in this list, even if `CLAUDE_CODE_USE_BEDROCK`, `CLAUDE_CODE_USE_VERTEX`, or `CLAUDE_CODE_USE_FOUNDRY` is set.

If your organization sets your provider or gateway in the Enterprise Admin Console and you [signed in to that organization](#log-in-to-claude-code), see [where your requests go](https://claude.com/docs/third-party/claude-desktop/admin-console-claude-code#how-console-settings-reach-claude-code) instead.

Your session uses the gateway sign-in alone when all of these conditions are true:

* You start the session from a terminal or IDE
* Your machine's [managed settings](/docs/en/managed-settings) set [`forceLoginMethod`](/docs/en/settings-reference#forceloginmethod) to `"gateway"` or set [`forceLoginGatewayUrl`](/docs/en/settings-reference#forcelogingatewayurl)
* You don't select a cloud provider through a variable such as `CLAUDE_CODE_USE_BEDROCK` or `CLAUDE_CODE_USE_VERTEX`

See [Administrator policy requires a Cloud gateway sign-in](/docs/en/errors#administrator-policy-requires-a-cloud-gateway-sign-in) for what you see when another credential is still on the machine. Requires Claude Code v2.1.261 or later, or v2.1.265 or later on a machine that sets only `forceLoginGatewayUrl`.

If you have an active Claude subscription but also have `ANTHROPIC_API_KEY` set in your environment, Claude Code uses the API key once you approve it. This can cause authentication failures if the key belongs to a disabled or expired organization.

Run `unset ANTHROPIC_API_KEY` to fall back to your subscription, and check `/status` to confirm which method is active. When a login and an API key are both configured, `/status` marks the credential that isn't in use.

[Cloud sessions](/docs/en/claude-code-on-the-web) always use your subscription credentials. If you set `ANTHROPIC_API_KEY` or `ANTHROPIC_AUTH_TOKEN` in the cloud environment, it doesn't override your subscription credentials.

#### Anthropic profiles and federation credentials

A profile is a named [credential configuration file](https://platform.claude.com/docs/en/manage-claude/wif-reference#profile-configuration-file) in your [Anthropic configuration directory](https://platform.claude.com/docs/en/manage-claude/wif-reference#configuration-directory), by default `~/.config/anthropic` on macOS and Linux or `%APPDATA%\Anthropic` on Windows.

Claude Code uses profiles with these auth modes:

* **`oidc_federation`**: you set up the profile for [Workload Identity Federation (WIF)](https://platform.claude.com/docs/en/manage-claude/workload-identity-federation)
* **`user_oauth`**: you ran [`ant auth login`](https://platform.claude.com/docs/en/cli-sdks-libraries/cli/authentication) or [signed in to a Console account without an API key](#sign-in-without-an-api-key)

Claude Code doesn't read profiles or federation variables in [bare mode](/docs/en/headless#start-faster-with-bare-mode), in Claude Desktop, or in cloud sessions.

When Claude Code reads profiles or federation variables, it checks three sources in this order and stops at the first one that is set:

| Source | Set by | Rank against a claude.ai login |
| :- | :- | :- |
| Named profile | `ANTHROPIC_PROFILE` | Above, whichever auth mode the profile has |
| Federation variables | `ANTHROPIC_FEDERATION_RULE_ID` and `ANTHROPIC_ORGANIZATION_ID`, both set. To exchange your identity token, Claude Code also reads other [WIF variables](https://platform.claude.com/docs/en/manage-claude/wif-reference#environment-variables), such as `ANTHROPIC_IDENTITY_TOKEN_FILE` | Above |
| Active profile | The [`active_config` file](https://platform.claude.com/docs/en/manage-claude/wif-reference#active-profile) in your configuration directory, or a profile named `default` | Above when its auth mode is `oidc_federation`; below a claude.ai login that still works when its auth mode is `user_oauth`. For an expired login, see [After the login expires](#after-the-login-expires) |

If `/login` saved a [Claude Console](#claude-console-authentication) API key, Claude Code ranks that key above these sources. To remove it, [run `/logout`](/docs/en/troubleshoot-install#not-logged-in-or-token-expired).

To confirm which source Claude Code chose, run `/status`. A `Profile` row names the source in place of the `Login method` row. When the profile is the credential in use, `Organization` and `Email` rows show its account.

#### Stop using an Anthropic profile or federation credentials

Features that need your claude.ai login, such as [claude.ai connectors](/docs/en/mcp#use-mcp-servers-from-claude-ai) and [`/schedule`](/docs/en/routines), aren't available while a [profile or federation variables](#anthropic-profiles-and-federation-credentials) supply your credential.

To use those features, switch to your claude.ai login:

1. Stop using the profile or federation variables that supply your credential:
   * **[Named profile or federation variables](#anthropic-profiles-and-federation-credentials)**: unset `ANTHROPIC_PROFILE` or either federation variable in the shell where you start Claude Code. Also remove that variable [wherever else you set it](/docs/en/env-vars#set-environment-variables), such as `~/.zshrc` or `~/.claude/settings.json`.
   * **[Active profile](#anthropic-profiles-and-federation-credentials), if you last signed in to it from Claude Code [with a Console account and no API key](#sign-in-without-an-api-key)**: run `/logout`
   * **Active profile, if you last signed in to it with [`ant auth login`](https://platform.claude.com/docs/en/cli-sdks-libraries/cli/authentication)**: run `ant auth logout` in your shell
   * **Any other active profile**: move the [profile's file](https://platform.claude.com/docs/en/manage-claude/wif-reference#file-layout) out of `configs/` in your [Anthropic configuration directory](https://platform.claude.com/docs/en/manage-claude/wif-reference#configuration-directory)
2. Restart Claude Code
3. Run `/login` to select your claude.ai account

If `/status` still shows a `Profile` row, repeat these steps for the remaining profile or federation variables.

### Generate a long-lived token

For CI pipelines, scripts, or other environments where interactive browser login isn't available, generate a one-year OAuth token with `claude setup-token`:

```bash theme={null}
claude setup-token
```

The command opens the same browser authorization flow as `/login`, and the token prints to the terminal after you approve access in the browser. It does not save the token anywhere; copy it and set it as the `CLAUDE_CODE_OAUTH_TOKEN` environment variable wherever you want to authenticate:

> [tab] macOS, Linux, WSL
>
> ```bash theme={null}
> export CLAUDE_CODE_OAUTH_TOKEN=your-token
> ```

> [tab] Windows PowerShell
>
> ```powershell theme={null}
> $env:CLAUDE_CODE_OAUTH_TOKEN = "your-token"
> ```

> [tab] Windows CMD
>
> ```batch theme={null}
> set CLAUDE_CODE_OAUTH_TOKEN=your-token
> ```

This token authenticates with your claude.ai account and requires a plan that includes Claude Code, such as Pro, Max, Ultra, Team, or Enterprise. It can't establish [Remote Control](/docs/en/remote-control) sessions or fetch [claude.ai connectors](/docs/en/mcp#use-mcp-servers-from-claude-ai). MCP servers you configure locally still work.

[Bare mode](/docs/en/headless#start-faster-with-bare-mode) does not read `CLAUDE_CODE_OAUTH_TOKEN`. If your script passes `--bare`, authenticate with `ANTHROPIC_API_KEY` or an `apiKeyHelper` instead.