# Auto mode classifier request charges
Source: https://code.claude.com/docs/en/auto-mode-classifier-billing

Resolve Claude Code's auto mode notice saying this session isn't eligible: what it means, why it appears, and what to do.

In [auto mode](/docs/en/permission-modes#eliminate-prompts-with-auto-mode), a classifier checks actions such as shell commands and network requests before they run. Wherever [server-side checks are on](/docs/en/permission-modes#server-side-classifier-review), the server performs most of those checks as part of the session's own model requests.

This notice means the server's checks aren't reaching your session, so Claude Code is making its own classifier requests instead:

```text theme={null}
We're changing auto mode to no longer charge for classifier requests in Claude Code. However, this session isn't eligible.
```

Auto mode keeps working, and on your account those requests count toward your token usage as before, unless [the API has stopped accepting them](#stop-approval-prompts-behind-a-gateway).

The most common cause is an LLM gateway or proxy between Claude Code and the API, and when Claude Code can identify one, the notice names it. Press **Enter** to continue. If a gateway is the cause, see [Make the session eligible](#make-the-session-eligible) to keep the notice from appearing in new sessions.

## Respond to the notice

When you see the notice at the Claude Code prompt, Claude Code pauses the action it was about to check until you answer:

* **Press Enter to continue**: the paused action and the rest of the session use Claude Code's own classifier requests, billed as token usage as before, unless [the API has stopped accepting them](#stop-approval-prompts-behind-a-gateway). The notice doesn't appear again in that session. When the notice named a gateway, acknowledging it keeps it from reappearing on this machine for 24 hours.
* **Press Esc or Ctrl+C to cancel**: the paused action doesn't run and the current turn stops, with the session still in auto mode. The notice appears again before the next checked action.
* **Stop using auto mode**: after you answer, switch permission modes with `Shift+Tab`.

Your session continues in auto mode when the notice can't wait for an answer, as in [non-interactive mode](/docs/en/headless). On v2.1.337 or later, if [the API has stopped accepting Claude Code's own classifier requests](#stop-approval-prompts-behind-a-gateway), Claude Code can deny the actions auto mode would check.

With `-p`, look for the notice's text on stderr. In `stream-json` output, the notice is a `system` warning message, which Agent SDK applications can read from the message stream. After you acknowledge a notice naming a gateway, Claude Code can skip the notice's text on this machine for 24 hours.

## Stop approval prompts behind a gateway

When server-side checks aren't reaching your session and the API has stopped accepting Claude Code's fallback classifier requests, you approve most actions auto mode would check, or they're denied. In a terminal, you see `Auto mode can't check actions in this session, so this one needs your approval`. On v2.1.337 or later, the VS Code panel and the Desktop Code tab ask too.

On v2.1.337 or later, Claude Code denies an action instead of asking in `-p` runs, background sessions, [agent teammates' split panes](/docs/en/agent-teams#choose-a-display-mode), Desktop routines, and, by default, the Agent SDK. It also denies instead of asking if `autoMode.soft_deny` or `autoMode.hard_deny` rules come from managed settings or the `--settings` flag.

On v2.1.337 or later, follow these steps to stop the prompts or denials:

1. Have your gateway pass the server's checks through, as [Make the session eligible](#make-the-session-eligible) describes.
2. Remove `CLAUDE_CODE_AUTO_MODE_SERVER=0` if you set it, and `CLAUDE_CODE_DISABLE_EXPERIMENTAL_BETAS=1` if your gateway doesn't need it. Either variable can turn the server's checks off, and the `0` doesn't stop the prompts or denials.
3. Restart Claude Code. `/clear` isn't enough.

Pressing **Enter** at the classifier charge notice doesn't stop these prompts. If Claude Code offers to switch you to accept edits mode, that mode has no safety check.

## Make the session eligible

If a gateway keeps auto mode's server-side checks from reaching your sessions and you don't run it, send the requirements below to your company's admin or your gateway provider. Where [the upstream accepts the format that the gateway receives](/docs/en/llm-gateway-protocol#format-mismatch-with-the-upstream), Claude Code expects the gateway to pass requests and responses through unchanged, as the [gateway compatibility guide](/docs/en/llm-gateway-protocol#feature-pass-through) describes:

* **Requests**: to let the checks through, the gateway forwards both the `anthropic-beta` header and the `safeguards` body field unchanged, because [the two travel as a pair](/docs/en/llm-gateway-protocol#beta-header-and-body-field-pairs). On the [Amazon Bedrock InvokeModel format](/docs/en/llm-gateway-protocol#api-formats), it forwards the `anthropic_beta` body field in place of the header.
* **Responses**: the gateway returns responses and streaming events without dropping fields or rewriting tool-use IDs. To let the checks' results through, it keeps the `safeguard_results` field.

Once your gateway does this, remove [`CLAUDE_CODE_AUTO_MODE_SERVER=0`](/docs/en/env-vars) if you set it. New sessions then use the server's checks again. `CLAUDE_CODE_AUTO_MODE_SERVER` is a temporary setting and may be removed in a later release.

Before [February 16, 2027](#when-the-fallback-ends), if you set `CLAUDE_CODE_DISABLE_EXPERIMENTAL_BETAS=1` and leave `CLAUDE_CODE_AUTO_MODE_SERVER` unset, you turn the server's checks off, except as [Disable pre-release capabilities](/docs/en/llm-gateway-protocol#disable-pre-release-capabilities) describes.

### When Claude Code's own classifier requests end

From February 16, 2027, at 18:00 UTC, if you set `CLAUDE_CODE_AUTO_MODE_SERVER=0`, Claude Code v2.1.345 or later no longer sends its own classifier requests, on any provider. Outside [cloud sessions](/docs/en/claude-code-on-the-web), Claude Code also ignores the `0` from that date and asks the server to check each action that needs a check. To avoid those checks for most actions, use [Manual or Accept edits mode](/docs/en/permission-modes#switch-permission-modes).

On the Anthropic API, directly or through `ANTHROPIC_BASE_URL`, the server's checks also stay on from February 16, 2027, if you set `CLAUDE_CODE_DISABLE_EXPERIMENTAL_BETAS=1`. Behind a gateway, [approval prompts](#stop-approval-prompts-behind-a-gateway) or denials can already replace Claude Code's own classifier requests, whatever `CLAUDE_CODE_AUTO_MODE_SERVER` is set to.

#### Keep auto mode's checks

To keep auto mode's checks, follow these steps before February 16, 2027:

1. Update each Claude Code you run to v2.1.345 or later, with [the steps for each install](/docs/en/errors#claude-code-does-not-support-this-model). From that date, on an earlier version, you can see a permission prompt, a denial, or [a request error](/docs/en/errors#auto-mode-needs-a-newer-version-of-claude-code).
2. Follow [the steps that stop the approval prompts or denials](#stop-approval-prompts-behind-a-gateway).
3. To see whether the server checks a setup, test it on v2.1.345 or later as [Debug auto mode checks](/docs/en/llm-gateway-protocol#debug-auto-mode-checks) describes. That section also covers a gateway that needs `CLAUDE_CODE_DISABLE_EXPERIMENTAL_BETAS=1`.

#### Sessions without the server's checks

From February 16, 2027, you approve actions that auto mode would check, or [Claude Code denies them](#stop-approval-prompts-behind-a-gateway), in sessions such as these:

* Sessions with a non-Claude model, which Anthropic [doesn't support](/docs/en/llm-gateway)
* Sessions behind a gateway that doesn't forward [what the checks need](#make-the-session-eligible)
* Sessions in a [region without the checks yet](#why-the-notice-appears)

Actions that auto mode would check include shell commands that change something. Read-only actions and most file edits in your working directory still run without asking, apart from [protected paths](/docs/en/permission-modes#protected-paths).

In sessions without the server's checks, you see the same approval prompts or denials in [plan mode](/docs/en/permission-modes#analyze-before-you-edit-with-plan-mode) when it uses auto mode's checks. To avoid them, you can [switch permission modes](/docs/en/permission-modes#switch-permission-modes). For `-p` and Agent SDK runs, you can use [`dontAsk` mode](/docs/en/permission-modes#allow-only-pre-approved-tools-with-dontask-mode) with allow rules.

## Why the notice appears

On a Pro, Max, Ultra, or Team plan, you never see the notice. To find out which sessions ask the server for the classifier checks, see [Server-side classifier review](/docs/en/permission-modes#server-side-classifier-review). If you see the notice, check for these usual causes:

* **An LLM gateway or proxy is in the path**: one that strips or rewrites request headers, drops request fields it doesn't recognize, or edits responses. The server then never receives the request for checks, or Claude Code never receives the results. When your configuration or the responses identify the gateway, the notice names it.
* **Server-side checks haven't reached your platform, region, or credential yet**: whether a platform or region performs them depends on that platform's rollout. If you see the notice with no gateway or proxy in the path and it keeps appearing, this is the likely cause. To confirm, contact support or your company's admin, or report it with `/feedback`.

To check a session that's in auto mode, run `/status` at the Claude Code prompt: its **Auto mode server** row reads `Enabled` while the server's checks decide the session's actions and `Disabled` once the session has fallen back.

When a gateway cuts responses short or rewrites the results into a form Claude Code can't read, you get denials with no verdict in place of this notice; see [Server-side classifier review](/docs/en/permission-modes#server-side-classifier-review).

## Find classifier requests in your usage data

If you use credentials such as an API key, [cloud account](/docs/en/third-party-integrations), or Enterprise `/login` sign-in, your `/usage` and OpenTelemetry totals include Claude Code's own classifier requests on v2.1.326 and later:

* **In the [`/usage`](/docs/en/costs#track-your-costs) dialog in your terminal**: find the [classifier's model](/docs/en/permission-modes#default-classifier-model), Claude Sonnet 5 by default, under the `Usage by model` label. The row includes any other usage of that model.
* **In the [cost](/docs/en/monitoring-usage#cost-counter) and [token](/docs/en/monitoring-usage#token-counter) metrics**: filter for `"auxiliary"` in the `query_source` attribute and group by the `model` attribute. The result includes any other `"auxiliary"` usage of the classifier's model.
* **In [`api_request` events](/docs/en/monitoring-usage#api-request-event)**: filter for `"auto_mode"` in the `query_source` attribute to see individual requests. The result can include other auto mode checks. Requires Claude Code v2.1.349 or later.

You won't find the individual requests in the [session transcript](/docs/en/sessions#where-transcripts-are-stored).

## Related resources

* [Auto mode](/docs/en/permission-modes#eliminate-prompts-with-auto-mode): what auto mode is and what it blocks by default
* [Server-side classifier review](/docs/en/permission-modes#server-side-classifier-review): which sessions ask the server to check actions, and the Claude Code version each one requires
* [Gateway compatibility guide](/docs/en/llm-gateway-protocol#feature-pass-through): what breaks when a gateway strips headers or body fields
* [The server returned no safety verdict](/docs/en/errors#the-server-returned-no-safety-verdict): the denial you see when the server gives no verdict for an action
* [Manage costs effectively](/docs/en/costs): track token usage and reduce Claude Code costs