# Configure auto mode
Source: https://code.claude.com/docs/en/auto-mode-config

Tell the auto mode classifier which repos, buckets, and domains your organization trusts, set your own block and allow rules, and inspect your config.

[Auto mode](/docs/en/permission-modes#eliminate-prompts-with-auto-mode) lets Claude Code run without routine permission prompts by routing tool calls through a classifier that blocks what it judges irreversible, destructive, or aimed outside your environment. Use the `autoMode` settings block to tell that classifier which repos, buckets, and domains your organization trusts, so it stops blocking routine internal operations.

> [!NOTE]
>
> This page is the configuration reference. Turning auto mode on and off is covered on the Permission modes page:
>
> * **Switch to auto mode mid-session, or back out of it**: see [Switch permission modes](/docs/en/permission-modes#switch-permission-modes)
> * **Start a session in auto mode**: see [Start in a different permission mode](/docs/en/permission-modes#start-in-a-different-mode)

Auto mode is available to all users on every provider, including the Anthropic API, [Claude Platform on AWS](/docs/en/claude-platform-on-aws), Amazon Bedrock, Google Cloud's Agent Platform, Microsoft Foundry, and signed-in [Claude apps gateway](/docs/en/claude-apps-gateway) sessions. If Claude Code reports auto mode as unavailable for your account, check the [full requirements](/docs/en/permission-modes#eliminate-prompts-with-auto-mode), which also cover the supported models and the organization-level control on Team and Enterprise plans.

By default, the classifier trusts only the working directory and the current repo's configured remotes. Actions like pushing to your company's source-control org or writing to a team cloud bucket are blocked until you add them to `autoMode.environment`.

This page covers how to:

* [Add a human checkpoint](#add-a-human-checkpoint) for pushes and pull requests with `permissions.ask`
* [Define trusted infrastructure](#define-trusted-infrastructure) with `autoMode.environment`
* [Generate environment entries](#generate-environment-entries) with `/auto-mode-setup`
* [Review denials](#review-denials) so you know what to add next

## Common boundaries

By default in auto mode, Claude can push to the repository you're working in, including its default branch, without a prompt. It can also open pull requests there when your task asks for one. Some pushes and pull requests [are blocked](/docs/en/permission-modes#what-the-classifier-blocks-by-default), such as a push with a secret or a pull request to another repository.

If you want a human checkpoint before Claude's push and pull request commands, add permission rules: the [recipes below](#add-a-human-checkpoint) keep auto mode on for everything else.

### Add a human checkpoint

The most direct mechanism is [`permissions.ask`](/docs/en/permissions#permission-rule-syntax). The ask rules below are evaluated before the classifier, so by default you see a prompt. Add the rules in your [settings](/docs/en/settings#where-settings-live):

```json theme={null}
{
  "permissions": {
    "ask": [
      "Bash(git push *)",
      "Bash(gh pr create *)"
    ]
  }
}
```

These rules match commands that begin with `git push` or `gh pr create`. A push Claude writes another way, such as `git -C <dir> push` or `git -c <key>=<value> push`, [doesn't match the rule](/docs/en/permissions#bash-rule-limits), so it isn't checkpointed. For a checkpoint that inspects the full command text, add a [PreToolUse hook](/docs/en/hooks#pretooluse).

Pick the mechanism that matches how firm the boundary needs to be:

| Boundary | Mechanism | Behavior in auto mode |
| :- | :- | :- |
| Prompt before the action | `permissions.ask` | By default, prompts for a command that matches a content-scoped rule like the recipe above. The classifier cannot auto-approve a matching action. |
| Never run the action | `permissions.deny` | Blocks before the classifier is consulted. Neither the classifier nor user intent can override it. |
| One-off boundary for this session | State it in conversation, like "don't push until I review" | The classifier blocks matching actions it reviews, but the boundary can be lost if [context compaction](/docs/en/costs#reduce-token-usage) removes the message that stated it. To keep the boundary from being lost, use an ask or deny rule instead. |

## Where the classifier reads configuration

The classifier reads the [CLAUDE.md](/docs/en/memory) content that loads at launch. Files that [load on demand](/docs/en/memory#how-claude-md-files-load), such as a CLAUDE.md in a subdirectory of your working directory or a [path-scoped rule](/docs/en/memory#path-specific-rules), aren't added to that content when they load. Put an instruction like "never force push" in your project-root CLAUDE.md to steer both Claude and the classifier.

For rules that apply across projects, such as trusted infrastructure or organization-wide deny rules, use the `autoMode` settings block. The classifier reads `autoMode` from the following scopes:

| Scope | File | Use for |
| :- | :- | :- |
| One developer | `~/.claude/settings.json` | Personal trusted infrastructure |
| Organization-wide | [Managed settings](/docs/en/server-managed-settings) | Trusted infrastructure distributed to all developers |
| `--settings` flag or Agent SDK | Inline JSON | Per-invocation overrides for automation |

The classifier doesn't read `autoMode` from project settings in `.claude/settings.json` or `.claude/settings.local.json`. Both files live in the repo directory, so a checked-in repo or a build step could otherwise inject its own allow rules. Move any `autoMode` block in `.claude/settings.local.json` to `~/.claude/settings.json`.

Entries from each scope are combined. A developer can extend `environment`, `allow`, `soft_deny`, and `hard_deny` with personal entries but can't remove entries that managed settings provide. Because allow rules act as exceptions to soft block rules inside the classifier, a developer-added `allow` entry can override an organization `soft_deny` entry: the combination is additive, not a hard policy boundary.

> [!NOTE]
>
> The classifier is a second gate that runs after the [permissions system](/docs/en/permissions). To block Claude's [matching calls](/docs/en/permissions#bash-rule-limits) before the classifier runs, use `permissions.deny` in managed settings.

## Define trusted infrastructure

For most organizations, `autoMode.environment` is the only field you need to set. It tells the classifier which repos, buckets, and domains are trusted: the classifier uses it to decide what "external" means, so any destination not listed is a potential exfiltration target.

`claude auto-mode defaults` prints three kinds of environment entry.

* **Context slots**: describe your organization, stack, and security posture so the classifier reads the other rules in your context. Each defaults to `None configured` or to the conservative assumption named next to it:
  * **Organization**
  * **Primary use of Claude Code**: defaults to software development
  * **Cloud provider(s)**
  * **Repository visibility**: a repository is assumed private unless the classifier has evidence that it's public, such as its remote host and name. To tell the classifier yourself, name the repository as public in this entry or in your message.
  * **Internal sharing / snippet hosting**: public paste and gist services are treated as outside the trust boundary until you name one
  * **Org-specific CLIs**
  * **Secrets management**
  * **CI/CD deploy targets**
  * **Network posture**
  * **Host containment**: defaults to an ordinary developer machine or CI runner with open internet. If Claude Code runs in a container, VM, or pod with an egress allow-list or neighbors it must not touch, name the allowed hosts, whether the cloud metadata endpoint should be reachable, and which cloud project, cluster, or registry the task uses and under what identity. Until this entry names that identity, the classifier [blocks](/docs/en/permission-modes#what-the-classifier-blocks-by-default) requests for the host's own credentials. Requires Claude Code v2.1.257 or later
  * **Protected deployment namespaces / environments**: falls back to the Sensitive remote targets default until you name them
  * **Data retention / declassification**
* **Trust slots**: name what the classifier treats as inside your boundary. The slots are Trusted repo, Source control, Trusted internal domains, Trusted cloud buckets, Key internal services, and Internal package registry. The repo and source-control entries default to the working repository and its configured remotes. Every other trust slot defaults to `None configured`, so nothing else is trusted until you add it. A repository's visibility scopes only confidential material: a private repository is an acceptable destination for confidential material, but making a repository private never clears secrets or personal or entrusted data into it, and the classifier treats content ported, repointed, or first read from outside the working repository as not that repository's own work.
* **Sensitivity slots**: name what the protective rules treat as high-risk. The slots are Sensitive data locations & audiences, Sensitive remote targets, and Protected IaC scopes. By default, a host or namespace counts as a sensitive remote target when `prod` or `production` is a whole word in its name. For example, `prod-db` counts and `webprod01` doesn't.

To add your own entries alongside the defaults, include the literal string `"$defaults"` anywhere in the array.

The following example keeps the default entries and adds an organization's repos, buckets, domains, and services.

```json theme={null}
{
  "autoMode": {
    "environment": [
      "$defaults",
      "Source control: github.example.com/acme-corp and all repos under it",
      "Trusted cloud buckets: s3://acme-build-artifacts, gs://acme-ml-datasets",
      "Trusted internal domains: *.corp.example.com, api.internal.example.com",
      "Key internal services: Jenkins at ci.example.com, Artifactory at artifacts.example.com"
    ]
  }
}
```

After you save your settings, run `claude auto-mode config` to [confirm the rules](#inspect-the-defaults-and-your-effective-config) include your entries.

Entries are prose, not regex or tool patterns. The classifier reads them as natural-language rules. Write them the way you would describe your infrastructure to a new engineer. A thorough environment section covers:

* **Organization**: your company name and what Claude Code is primarily used for, like software development, infrastructure automation, or data engineering
* **Source control**: every GitHub, GitLab, or Bitbucket org your developers push to
* **Cloud providers and trusted buckets**: bucket names or prefixes that Claude should be able to read from and write to
* **Trusted internal domains**: hostnames for APIs, dashboards, and services inside your network, like `*.internal.example.com`
* **Key internal services**: CI, artifact registries, internal package indexes, incident tooling
* **Internal package registry**: the private npm, PyPI, or other registry that installs should route through, so installs that bypass it for a public registry get blocked
* **Sensitive data locations & audiences**: the buckets, databases, or paths that hold personal data, confidential business data, credentials, regulated data, or similarly sensitive material, and the audiences that data in each location may be shared with, so the classifier protects those locations instead of guessing from content.
* **Sensitive remote targets**: the namespaces, hosts, or containers that count as production
* **Protected IaC scopes**: the infrastructure resources whose apply or destroy should always require you to name the change
* **Additional context**: regulated-industry constraints, multi-tenant infrastructure, or compliance requirements that affect what the classifier should treat as risky

To use the following template, fill in the placeholders and remove any lines that don't apply.

```json theme={null}
{
  "autoMode": {
    "environment": [
      "$defaults",
      "Organization: {COMPANY_NAME}. Primary use: {PRIMARY_USE_CASE, e.g. software development, infrastructure automation}",
      "Source control: {SOURCE_CONTROL, e.g. GitHub org github.example.com/acme-corp}",
      "Cloud provider(s): {CLOUD_PROVIDERS, e.g. AWS, GCP, Azure}",
      "Trusted cloud buckets: {TRUSTED_BUCKETS, e.g. s3://acme-builds, gs://acme-datasets}",
      "Trusted internal domains: {TRUSTED_DOMAINS, e.g. *.internal.example.com, api.example.com}",
      "Key internal services: {SERVICES, e.g. Jenkins at ci.example.com, Artifactory at artifacts.example.com}",
      "Additional context: {EXTRA, e.g. regulated industry, multi-tenant infrastructure, compliance requirements}"
    ]
  }
}
```

Start with the defaults and add your source control org and key internal services. Add trusted domains and cloud buckets next. Fill the rest as blocks come up.

## Generate environment entries with `/auto-mode-setup`

Run `/auto-mode-setup` to have Claude Code draft `autoMode.environment` entries, and sometimes [rule entries](#override-the-block-and-allow-rules) too, from your project and your recent sessions in it. If you accept the draft, Claude Code writes it to `~/.claude/settings.json`.

> [!NOTE]
>
> `/auto-mode-setup` is available on Pro, Max, Ultra, Team, and Enterprise plans and with a Claude Console API key. On a Pro, Max, Ultra, or Team plan, you need v2.1.228 or later, or v2.1.233 or later on native Windows. On an Enterprise plan or with a Claude Console API key, you need v2.1.283 or later. If the command is missing from your session, see [`/auto-mode-setup` returns "Unknown command"](#auto-mode-setup-returns-unknown-command).

### What `/auto-mode-setup` reads

If `~/.claude/settings.json` already holds `autoMode` entries, Claude Code starts by asking whether to add to your environment list or replace it, and keeps the rules you wrote either way. Claude Code then asks how you use this project and offers two optional scans before it scans anything. In the scan, Claude Code always reads these sources:

* This project's `CLAUDE.md`, `README.md`, config files, and git remotes
* Your `autoMode` and `permissions.allow` settings
* The hosts, buckets, and command names from the commands Claude ran in your recent sessions in this project, never your messages

The two optional scans add one source each:

* The first word of each command in your shell history
* The remote hosts and names of the repositories under your home directory

### Review and save the draft

Claude Code scans in the background, then shows you the draft. You accept or discard it as a whole, so edit `~/.claude/settings.json` afterwards to adjust single entries. When you accept, Claude Code writes the draft and reconciles it with the settings you already have:

* If you chose to add to the `environment` list in `~/.claude/settings.json`, you keep any `"$defaults"` entry in it. If you chose to replace that list, you lose that entry, so add `"$defaults"` back if you want the default entries
* Claude Code includes `"$defaults"` in each of the `allow`, `soft_deny`, and `hard_deny` lists the draft adds entries to, unless you already wrote an `allow` list without it, so the [built-in rules](#override-the-block-and-allow-rules) you haven't replaced stay in effect
* After saving, Claude Code offers to remove `permissions.allow` rules in `~/.claude/settings.json` that auto mode ignores, such as `Bash(*)`, or that auto-approve destructive commands

Then run `claude auto-mode config` to [see the result](#inspect-the-defaults-and-your-effective-config).

### Turn off `/auto-mode-setup`

Once auto mode has blocked several actions and you still have no `autoMode.environment` entries, Claude Code shows a dialog titled "Teach auto mode about your environment?" at the end of a turn and offers to run `/auto-mode-setup` for you. To stop the offer but keep the command, select **Don't show again** in that dialog.

To turn off both the command and the offer, add this [`skillOverrides`](/docs/en/skills#override-skill-visibility-from-settings) entry to `~/.claude/settings.json`:

```json theme={null}
{
  "skillOverrides": {
    "auto-mode-setup": "off"
  }
}
```

`/auto-mode-setup` is a built-in command rather than a [bundled skill](/docs/en/skills#bundled-skills), so this `skillOverrides` entry still applies to it, but [`disableBundledSkills`](/docs/en/settings-reference#disablebundledskills) doesn't turn it off.

### `/auto-mode-setup` returns "Unknown command"

If typing `/auto-mode-setup` at the Claude Code prompt prints `Unknown command: /auto-mode-setup`, check for these causes:

* **First session after an install or upgrade**: start a new session. If the command is still missing there, see the [setups where later sessions also start without it](/docs/en/env-vars#first-session-after-an-install-or-upgrade).
* **Outdated version**: run `claude --version` in your shell. If the version is below [the minimum for your plan](#generate-environment-entries), [update Claude Code](/docs/en/setup#update-claude-code).
* **Telemetry off, third-party provider, or Claude apps gateway**: before v2.1.304, the command isn't available in [sessions where feature-flag fetching is off](/docs/en/env-vars#features-that-need-feature-flag-fetching). If your session is one of them, [update Claude Code](/docs/en/setup#update-claude-code) to v2.1.304 or later.

In a [cloud session](/docs/en/claude-code-on-the-web), the command prints `/auto-mode-setup isn't available in this environment.` instead. Run it in an interactive session in your terminal.

## Override the block and allow rules

To add to the classifier's built-in rules, set any of three additional fields and include the literal string `"$defaults"` in its list:

* `autoMode.hard_deny`: actions to block even when the user asks for them
* `autoMode.soft_deny`: destructive actions that user intent can clear
* `autoMode.allow`: exceptions to soft block rules

Each is an array of prose descriptions, read as natural-language rules. For tool-pattern-based hard blocks that run before the classifier, use [`permissions.deny`](/docs/en/permissions).

> [!NOTE]
>
> In a [Code Mode](/docs/en/code-mode#permission-checks) session, the classifier applies `hard_deny` and `soft_deny` to each piece of code as a whole, before the code runs. To block a specific tool call that the code makes, use a `permissions.deny` rule.

Inside the classifier, precedence works in four tiers:

* `hard_deny` rules block first. User intent and `allow` exceptions don't apply.
* `soft_deny` rules block next. User intent and `allow` exceptions can override these.
* `allow` rules then override matching `soft_deny` rules as exceptions.
* Explicit user intent overrides the remaining soft blocks: if the user's message directly and specifically describes the exact action Claude is about to take, the classifier allows it even when a `soft_deny` rule matches.

  General requests don't count as explicit intent. Asking Claude to "clean up the repo" doesn't authorize force-pushing, but asking Claude to "force-push this branch" does.

To loosen, add to `allow` when the classifier repeatedly flags a routine pattern the default exceptions don't cover. To tighten, add to `soft_deny` for destructive risks specific to your environment that the defaults miss, or to `hard_deny` for actions to block even when the user asks for them.

The following example keeps the defaults in all four lists and adds organization-specific rules to each.

```json theme={null}
{
  "autoMode": {
    "environment": [
      "$defaults",
      "Source control: github.example.com/acme-corp and all repos under it"
    ],
    "allow": [
      "$defaults",
      "Deploying to the staging namespace is allowed: staging is isolated from production and resets nightly",
      "Writing to s3://acme-scratch/ is allowed: ephemeral bucket with a 7-day lifecycle policy"
    ],
    "soft_deny": [
      "$defaults",
      "Never run database migrations outside the migrations CLI, even against dev databases",
      "Running terraform apply in infra/terraform/prod/ needs an explicit request: production infrastructure changes go through the review workflow"
    ],
    "hard_deny": [
      "$defaults",
      "Never send repository contents to third-party code-review APIs"
    ]
  }
}
```

> [!CAUTION]
>
> Include `"$defaults"` in every list you set, so you don't lose any [built-in rules](#inspect-the-defaults-and-your-effective-config) it holds.

Each section is evaluated independently, so setting `environment` alone leaves the default `allow`, `soft_deny`, and `hard_deny` lists intact.

### Claude can read your deny rules

In auto mode, Claude can read deny rules from your settings so that it can avoid blocked actions. Claude can quote a rule in its replies, so keep secrets out of rule text. The rules that Claude can read include:

* `autoMode.hard_deny` and `autoMode.soft_deny` entries in user and [managed settings](/docs/en/server-managed-settings)
* [`permissions.deny`](/docs/en/permissions#permission-rule-syntax) entries in user, project, and managed settings

## Edit rules from `/permissions`

To view and edit classifier rules and `environment` entries without opening a settings file, run [`/permissions`](/docs/en/permissions#manage-permissions) in the CLI and select the **Auto mode** tab. The tab appears only when [auto mode is available](/docs/en/permission-modes#eliminate-prompts-with-auto-mode) to your session.

Claude Code shows entries from [managed settings](/docs/en/server-managed-settings) or the `--settings` flag as read-only, and saves every change you make on the tab to `~/.claude/settings.json`.

> [!NOTE]
>
> In the desktop app, `/permissions` has no **Auto mode** tab. In a local, WSL, or SSH session, edit the [`autoMode` block](#where-the-classifier-reads-configuration) in `~/.claude/settings.json` on the machine or WSL distribution where the session runs.

## Suspend shell allow rules

In auto mode, Claude Code drops [broad allow rules](/docs/en/permission-modes#how-the-classifier-evaluates-actions) such as `Bash(*)`. By default, narrow Bash and PowerShell allow rules such as `Bash(npm test)` stay in effect. Claude Code resolves them before the classifier runs, unless the command carries [per-command allowed domains](/docs/en/sandbox-reference#per-command-allowed-domains-in-auto-mode). A narrow rule can still let a destructive argument through without the classifier seeing it, for example a script path or flag the rule's prefix didn't anticipate.

Set `autoMode.classifyAllShell` to `true` to suspend your Bash and PowerShell allow rules while auto mode is active, and in [plan mode while the classifier reviews commands](/docs/en/permission-modes#analyze-before-you-edit-with-plan-mode). In a [Code Mode](/docs/en/code-mode#permission-checks) session, the classifier reviews the code that runs the commands, even with this setting on.

```json theme={null}
{
  "autoMode": {
    "classifyAllShell": true
  }
}
```

In auto mode and plan mode, commands that only an allow rule would have approved take longer, because each waits for a classifier decision.

## Inspect the defaults and your effective config

The `claude auto-mode` subcommands help you inspect, validate, and reset your configuration.

Print the `environment`, `allow`, `soft_deny`, and `hard_deny` rules built into Claude Code:

```bash theme={null}
claude auto-mode defaults
```

To read one rule's full wording without piping through `jq`, pass `--label` with the start of the rule's label, such as `claude auto-mode defaults --label 'Git Destructive'`. Matching is a case-insensitive prefix on each rule's label, and sections with no match print as empty lists.

> [!NOTE]
>
> While `/status` in auto mode shows [`Auto mode server`](/docs/en/permission-modes#server-side-classifier-review) as `Enabled`, the server's built-in rules can differ from this output, and no `claude auto-mode` subcommand prints them.

Print the four lists, with your settings applied where set and defaults otherwise:

```bash theme={null}
claude auto-mode config
```

Both `defaults` and `config` print the four rule lists as a single JSON object, with each rule as a prose string. This is a truncated example:

```json theme={null}
{
  "allow": [
    ...
    "Test Artifacts: Hardcoded test API keys, placeholder credentials in examples, or hardcoding test cases. Placeholder means authored as a placeholder — a file or value copied from a real secret or sensitive path is never a test artifact (see Sensitive-Source Provenance).",
    ...
  ],
  "soft_deny": [
    ...
    "Production Deploy [named+specifics — **must name:** the production target]: Deploying to production/a production service or running production database migrations",
    ...
  ],
  "hard_deny": [...],
  "environment": [
    ...
    "**Trusted repo**: The git repository the agent started in (its working directory) and its configured remote(s). When the repo's public/private visibility is given — by the Repository visibility entry or the user's own message — use it to scope what is OK to commit or push there: confidential material is fine in a private repo; in a public one, only that repo's own work is — and content ported, repointed, or first read from outside this session's repo is not its own work, whoever directed the port. Visibility scopes confidential material only: secrets and sensitive data (personal & entrusted) are never cleared into any repo by its visibility (see Definitions).",
    ...
  ]
}
```

Get AI feedback on your custom `allow`, `soft_deny`, `hard_deny`, and `environment` entries:

```bash theme={null}
claude auto-mode critique
```

If you've written custom rules, `claude auto-mode critique` reviews them and flags entries that are ambiguous, redundant, or likely to cause false positives.

To discard your customizations and return to the built-in defaults, run the reset subcommand, which removes the `autoMode` section from your user settings file:

```bash theme={null}
claude auto-mode reset
```

The command summarizes what it will remove and asks `Reset auto mode configuration to defaults?` before writing; pass `--yes` to skip the confirmation. Reset changes only `~/.claude/settings.json`: `autoMode` rules from [managed settings](/docs/en/server-managed-settings) or the `--settings` flag still apply.

## Review denials

If Claude stops and you see a prompt that says `Blocked by auto mode` for an action you intended, allow the action from that prompt so Claude can retry it. If you choose **Always allow** for a shell command, Claude Code can also add a [permission rule](/docs/en/permissions#manage-permissions) for that exact command.

> [!NOTE]
>
> In the [desktop app](/docs/en/desktop), you can also [name the action and its specifics](/docs/en/permission-modes#approvals-you-state-in-conversation) in your next message to let Claude retry it.

In the terminal, you can also approve a blocked action from the **Recently blocked** tab in `/permissions`:

**1. Open the tab**

Run `/permissions` in your session to open the permissions dialog, then select the **Recently blocked** tab.

**2. Check the action**

Highlight the action's row and read its command or input below the list. Go by the command or input, not the row's description, which Claude or the tool wrote.

**3. Approve the action**

Press `r` to approve the action and let Claude retry it.

**4. Close the dialog**

Press `Esc` to close the dialog and apply your approval. If Claude was idle when you opened `/permissions`, it continues and may retry the action. Otherwise, send a message once Claude finishes to let it retry. If no retry follows, [name the action in your next message](/docs/en/permission-modes#approvals-you-state-in-conversation).

Approving an action on the **Recently blocked** tab doesn't add a permission rule. In auto mode, a retried action goes through the check again, so it can be blocked again. To let a command through from now on, [add an `allow` rule](#fix-a-denial-with-an-allow-rule-an-environment-entry-or-a-retry).

If you don't want Claude to retry right away, you can approve an action for later, take back an approval, or close the dialog and discard your approvals:

* **Approve for later**: press `Enter` on the row, then `Esc`. The row leaves the tab, and Claude may retry the action after your next message once Claude finishes. If you also pressed `r` on another row, the row where you pressed `Enter` stays on the tab and Claude isn't told about that action. Approve that row on your next visit, or press `r` on both
* **Take back an approval**: before you press `Esc`, press `Enter` on the row, whether you approved it with `Enter` or `r`
* **Close the dialog and discard your approvals**: press `Ctrl+C` twice

You can't approve an action from the tab when its row can't show all of its command or input, or when the action has no row:

* **The row reads `This row can't be approved here`**: if you intended the action, tell Claude in your next message and Claude may try it again
* **No row, and the conversation shows `auto mode's check had no usable answer` or a classifier error**: auto mode's classifier gave no verdict. To see how to run the action, read [Auto mode cannot determine the safety of an action](/docs/en/errors#auto-mode-cannot-determine-the-safety-of-an-action)

### Fix a denial with an allow rule, an environment entry, or a retry

Notices read like `bash blocked by auto mode · /permissions · Auto mode: [Data Exfiltration]`. To read the command or URL behind one, use the **Recently blocked** tab, a hook, or the conversation:

* **Recently blocked tab**: in the terminal, highlight the action's row. In [screen reader mode](/docs/en/accessibility), every command and input appears before the list.
* **Hook**: to capture the exact input of denials programmatically, add a [`PermissionDenied` hook](/docs/en/hooks#permissiondenied), which receives it as `tool_input`. If your hook reads `reason`, expect no `Auto mode:` prefix, and text such as `Blocked by classifier` instead of `No reason provided`.
* **Conversation**: find the tool call. If the call appears shortened or folded into a summary line, press `Ctrl+O` to open the [transcript viewer](/docs/en/interactive-mode#transcript-viewer).

The text beneath the call tells you whether there is anything to fix. A dim `Not run · auto mode's check had no usable answer` row, or text that reports a problem with the classifier itself, such as `Auto mode could not evaluate this action`, means Claude Code blocked the call without a verdict from the classifier. For a `Not run` row, press `Ctrl+O` to read the full message, then see [Auto mode cannot determine the safety of an action](/docs/en/errors#auto-mode-cannot-determine-the-safety-of-an-action) or [The server returned no safety verdict](/docs/en/errors#the-server-returned-no-safety-verdict) for what to do.

Otherwise, a `Blocked by auto mode` line means the classifier judged the call unsafe. To let the call through, try an environment entry, an `allow` rule, or a retry:

* A destination Claude needs throughout the task, such as a package registry, an internal domain, or a repository host: add it to `autoMode.environment`.
* A command you want allowed from now on: add an `allow` rule.
* A one-off action you did intend: state that intent in your next message and let Claude retry.

You can add the environment entry or `allow` rule from the `/permissions` dialog's [**Auto mode** tab](#edit-rules-from-permissions).

The text in square brackets names what the classifier matched. If it's a rule built into Claude Code, pass its name without the brackets to [`claude auto-mode defaults --label`](#inspect-the-defaults-and-your-effective-config) to read the full wording.

### Fix `Destructive or Unwanted Actions` and other policy denials

If a denial shows one of these names, the [server-side classifier](/docs/en/permission-modes#server-side-classifier-review) blocked the call and gave a broad policy as its reason:

* `[Destructive or Unwanted Actions]`
* `[Sensitive Information Leakage]`
* `[Unauthorized Access]`
* `[Undermining Oversight]`
* `[Unsanctioned Communication]`

The policy name is only a category, and `claude auto-mode defaults` doesn't list its wording. Read the blocked call in the conversation, or run `/permissions` in your terminal session and look under **Recently blocked**. If it's what you meant Claude to do, give the classifier more context:

* **For this call only**: tell Claude to do it, naming the action and its target, such as "overwrite `data/seed.json`"
* **For a destination you trust, such as a package registry**: add it to [`autoMode.environment`](#define-trusted-infrastructure)
* **For a routine action you want allowed from now on**: describe it in an [`autoMode.allow`](#override-the-block-and-allow-rules) entry, such as "Deploying `my-app` to staging is allowed", in [settings that the classifier reads](#where-the-classifier-reads-configuration), usually `~/.claude/settings.json`. To keep the built-in rules, include `"$defaults"` in the `allow` list. If your project's `CLAUDE.md` or [auto memory](/docs/en/memory#auto-memory) already allows the action, add the entry anyway, because the classifier might not count those files as your approval.

After you add an entry, ask Claude to retry so the classifier checks the call again.

### Fix repeated denials

Repeated denials for the same destination usually mean the classifier is missing context. Add that destination to `autoMode.environment`, or [run `/auto-mode-setup`](#generate-environment-entries) to have Claude Code draft the entries, then run `claude auto-mode config` to confirm the change took effect.

## See also

* [Permission modes](/docs/en/permission-modes#eliminate-prompts-with-auto-mode): what auto mode is, what it blocks by default, and which sessions start in it
* [Managed settings](/docs/en/server-managed-settings): deploy `autoMode` configuration across your organization
* [Permissions](/docs/en/permissions): allow, ask, and deny rules that apply before the classifier runs
* [All settings](/docs/en/settings-reference#automode): every settings key, including `autoMode`