# Claude apps gateway for Amazon Bedrock, Claude Platform on AWS, Google Cloud, and Microsoft Foundry
Source: https://code.claude.com/docs/en/claude-apps-gateway

Run Claude Code through Amazon Bedrock, Claude Platform on AWS, Google Cloud, or Microsoft Foundry behind a self-hosted gateway with SSO sign-in, per-group model access, and OTLP telemetry.

> [!NOTE]
>
> The Claude apps gateway is designed for organizations that must, or prefer to, route inference through their own cloud provider, for example to meet [data residency](/docs/en/claude-apps-gateway-deploy#compliance-posture) requirements. If you don't have this requirement, and want access to other features such as SCIM provisioning or Claude Code on web and mobile, Claude Enterprise may be a better fit. To compare deployment methods, see [feature availability](/docs/en/feature-availability).
>
> Claude Code uses one sign-in at a time: a gateway sign-in takes the place of a Claude for Teams or Enterprise login. Gateway sessions don't fetch the [server-managed settings](/docs/en/server-managed-settings) you set in the claude.ai admin console, so deliver them from the gateway's [`managed` block](/docs/en/claude-apps-gateway-config#managed). Leave `forceLoginMethod` and `forceLoginOrgUUID` out of that block, or [some signed-in sessions exit at startup](/docs/en/claude-apps-gateway-config#client-side-managed-settings). See [Availability and limitations](#availability-and-limitations) for what gateway sessions lose.

Claude apps gateway is a self-hosted service that sits between your developers' Claude Code clients and your model provider. Developers sign in with your corporate identity provider (IdP) instead of holding API keys or cloud credentials. The gateway holds the upstream credential, enforces model access and [managed settings](/docs/en/managed-settings) by IdP group, and relays usage telemetry to your own observability stack.

It is included in the `claude` binary, so the same executable that runs Claude Code on a laptop runs the gateway server with `claude gateway --config gateway.yaml`.

Companion pages go deeper. The [configuration reference](/docs/en/claude-apps-gateway-config) covers every option in the YAML file the quickstart writes, and the [deployment guide](/docs/en/claude-apps-gateway-deploy) covers per-IdP setup, Kubernetes and Cloud Run deployment, and operations.

## Why Claude apps gateway

Claude apps gateway is Anthropic's own [gateway](/docs/en/gateways), tested alongside each Claude Code release. It forwards the [`anthropic-beta`](https://platform.claude.com/docs/en/api/beta-headers) values and request fields Claude Code sends without operators maintaining a separate allowlist.

A deployed gateway gives you these features:

* **Credentials**: the upstream API key or cloud credential lives only in your infrastructure. Developers authenticate with corporate SSO and receive [short-lived bearer tokens](/docs/en/claude-apps-gateway-config#session).
* **Access control**: your IdP groups map to model allowlists, [managed settings](/docs/en/managed-settings) policies, and [upstreams](/docs/en/claude-apps-gateway-config#send-each-team-to-its-own-upstream). The gateway enforces model access server-side and selects each group's managed settings policy, which the CLI applies at the [managed settings tier](/docs/en/settings#settings-precedence).
* **Telemetry**: each configured destination receives [OpenTelemetry Protocol (OTLP) metrics](/docs/en/monitoring-usage) with token counts, model, and user identity by default, with logs and traces as per-destination opt-ins.
* **Upstream routing**: clients speak the Anthropic Messages API to the gateway, and the gateway translates for each upstream, with failover between them. An upstream can be Amazon Bedrock, [Claude Platform on AWS](/docs/en/claude-platform-on-aws), [Claude Models on Google Cloud (Anthropic managed)](/docs/en/claude-apps-gateway-config#claude-models-on-google-cloud-anthropic-managed), Google Cloud's Agent Platform, Microsoft Foundry, or the Anthropic API. You can change regions, providers, or failover order without developers noticing or reconfiguring.

![Diagram showing Claude Code clients and Claude Desktop connecting over HTTPS with bearer tokens to a self-hosted Claude apps gateway inside your infrastructure, which signs users in against your IdP, stores auth state in PostgreSQL, relays telemetry to your OTLP collector, and forwards inference to Amazon Bedrock, Claude Platform on AWS, Google Cloud, Microsoft Foundry, or the Anthropic API](https://mintcdn.com/claude-code/gL7ZNMqlDOLl_1GR/images/claude-gateway-architecture.svg?fit=max\&auto=format\&n=gL7ZNMqlDOLl_1GR\&q=85\&s=ee639bd50f643e8f461a1fa9be3a6274)

To see which data reaches Anthropic, see [Data flow](/docs/en/claude-apps-gateway-deploy#data-flow).

### Other gateway implementations

If you already run an LLM gateway or API gateway that meets your needs, keep using it; [Other LLM gateways](/docs/en/llm-gateway) covers configuring Claude Code against it.

The [gateway compatibility guide](/docs/en/llm-gateway-protocol) documents what Claude Code expects from any gateway: the endpoints it calls, the headers and body fields to forward, and what stops working when they're stripped. A running Claude apps gateway also serves its own protocol reference at `GET /protocol`, which describes the endpoints it exposes to Claude Code clients: SSO sign-in, inference, managed settings delivery, model discovery, and telemetry. Fetch it with `curl https://claude-gateway.internal.example.com/protocol` from any deployed gateway, such as the one the [quickstart](#quickstart) below produces.

Breaking changes to the protocol are announced in advance, but indefinite backwards compatibility isn't guaranteed.

> [!NOTE]
>
> A gateway sign-in token identifies the developer who approved the sign-in, not the program that uses it. Claude Code signs in without a client ID or secret of its own, so a gateway has no way to verify which program is signing in. Any client can set `User-Agent` and other request fields, so use them for routing or metrics, not as proof that a request comes from Claude Code.

## Quickstart

This quickstart walks the minimal path: register an OAuth client in your IdP, write a `gateway.yaml`, run the gateway alongside Postgres with Docker Compose, and verify sign-in end to end. It uses an Amazon Bedrock upstream. To use another upstream, swap the `upstreams` block as shown in the [configuration reference](/docs/en/claude-apps-gateway-config#upstreams).

> [!NOTE]
>
> **Deploy on your private network.** `/login` refuses a gateway on a public address, because a trusted gateway can push settings that run commands on developer machines. Put the gateway behind an internal load balancer or VPN and give it a hostname that resolves to private IPs only. If your internal network is numbered from public IPv4 space your organization owns, see [Allow a gateway on public address space you own](#allow-a-gateway-on-public-address-space-you-own).

### Prerequisites

Have these in place before you start:

| You need | Details |
| - | - |
| Claude Code v2.1.195 or later | Both the machine running the gateway server and each developer's machine must be on v2.1.195 or later; run `claude update` to get the latest release. |
| OpenID Connect (OIDC) identity provider | Okta, Microsoft Entra ID, Google Workspace, Keycloak, or Dex, or any other OIDC-compliant IdP such as PingFederate. SAML and LDAP aren't supported. |
| PostgreSQL 11 or later | Backs the device sign-in flow and rate-limit counters. A managed PostgreSQL service works, including the smallest tier; see [which databases are supported](/docs/en/claude-apps-gateway-deploy#postgres). TLS via [`?sslmode=verify-full`](/docs/en/claude-apps-gateway-deploy#postgres) is recommended. PostgreSQL 11, 12, and 13 require Claude Code v2.1.290 or later on the gateway server. |
| Model upstream | Amazon Bedrock credentials, Claude Platform on AWS credentials, Google Cloud credentials, a Microsoft Foundry resource, or an Anthropic API key |
| HTTPS | The gateway must be reachable over `https://` from developer laptops and from any browser used for sign-in; the gateway serves the device-verification page on the same listener. Either provide a TLS cert via `listen.tls` or run behind a TLS-terminating ingress, and set `listen.public_url` to the external origin in both cases. At `/login`, Claude Code accepts a plain `http://` origin only when the gateway host is loopback: `localhost`, `127.0.0.1`, or `::1`. |
| Private-network address | Claude Code's `/login` requires the gateway's hostname or IP address to resolve only to private addresses: RFC 1918 and link-local ranges, CGNAT `100.64.0.0/10`, IPv6 ULA `fc00::/7` and loopback. See the [threat model](/docs/en/claude-apps-gateway-deploy#threat-model-summary). If your internal network is numbered from public IPv4 space your organization owns, [declare those blocks](#allow-a-gateway-on-public-address-space-you-own) so `/login` accepts a gateway there. |
| Linux runtime | The gateway server runs only on the native Linux binary. macOS works for local development. Windows isn't supported as a server platform. |

When `HTTPS_PROXY` or `HTTP_PROXY` applies to the gateway host, sign-in also needs either a proxy whose hostname resolves to private addresses or the gateway host in `NO_PROXY` on developer machines. If those machines also set `no_proxy`, add the gateway host there too, or model requests still go through the proxy.

### Steps

To run the gateway and sign in one developer, follow these steps:

**1. Register an OAuth client in your IdP**

Decide the gateway's hostname first, because the redirect URI must match it. Create a new OIDC web application and set the redirect URI to `https://claude-gateway.<your-domain>/oauth/callback`, where the host is the same value you set as [`listen.public_url`](/docs/en/claude-apps-gateway-config#listen) in step 3. Note the `client_id` and `client_secret`. Per-IdP instructions are in [Identity provider setup](/docs/en/claude-apps-gateway-deploy#identity-provider-setup).

**2. Provision a PostgreSQL database**

Give the gateway a database role that can create and alter tables, because the gateway runs its own schema migrations at boot. See [`store`](/docs/en/claude-apps-gateway-config#store).

**3. Write gateway.yaml**

Save this minimal config as `gateway.yaml`, with your own `public_url`, `oidc`, and [`upstreams`](/docs/en/claude-apps-gateway-config#upstreams) values:

```yaml gateway.yaml theme={null}
listen:
  host: 0.0.0.0
  port: 8080
  # Required unless host is a loopback address. Used for the IdP
  # redirect_uri and the discovery document.
  public_url: https://claude-gateway.internal.example.com

oidc:
  issuer: https://login.example.com        # must serve /.well-known/openid-configuration
  client_id: 0oa1example2
  client_secret: ${OIDC_CLIENT_SECRET}
  allowed_email_domains: [example.com]        # reject id_tokens outside your org
  userinfo_fallback: true                  # for IdPs whose id_token omits email/groups; harmless otherwise

session:
  jwt_secret: ${GATEWAY_JWT_SECRET}        # openssl rand -base64 32
  ttl_hours: 1                             # session lifetime

store:
  postgres_url: ${GATEWAY_POSTGRES_URL}    # managed Postgres: add ?sslmode=verify-full and trust its CA

upstreams:
  - provider: bedrock
    region: us-east-1
    auth: {}                               # empty: AWS default credential chain
                                           # (IRSA, EC2/ECS task role, env vars, ~/.aws)

# Models are translated per upstream automatically. The built-in catalog
# maps claude-opus-4-8 to us.anthropic.claude-opus-4-8, for example.
# Set false and add a `models:` list to expose only specific models.
auto_include_builtin_models: true
```

The gateway reads secrets through `${ENV_VAR}` expansion, so you can keep this file in version control. For provisioned-throughput ARNs, non-US regions, or [Opus 5.6 and Sonnet 5.6](/docs/en/claude-apps-gateway-config#offer-a-later-opus-or-sonnet), add a [`models`](/docs/en/claude-apps-gateway-config#models) block.

> [!NOTE]
>
> The Amazon Bedrock upstream needs an AWS principal with `bedrock:InvokeModel` and `bedrock:InvokeModelWithResponseStream` on both the `inference-profile/us.anthropic.*` ARNs and the underlying `foundation-model/anthropic.*` ARNs. It also needs Anthropic's one-time use case form submitted for the account from the Bedrock console's Model catalog.
>
> Supply the credential with IRSA on EKS, an ECS task role, or an EC2 instance profile rather than static keys. See [Amazon Bedrock](/docs/en/claude-apps-gateway-config#amazon-bedrock) for the IAM details.

**4. Run it**

Build a container image around the `claude` binary that meets the [image requirements](/docs/en/claude-apps-gateway-deploy#container-image), then run it alongside Postgres. The Compose file references the image as `registry.example.com/claude-gateway:<version>`; substitute your own registry and image tag:

```yaml docker-compose.yaml theme={null}
services:
  gateway:
    image: registry.example.com/claude-gateway:<version>
    ports: ["8080:8080"]
    volumes: ["./gateway.yaml:/etc/claude/gateway.yaml:ro"]
    environment:
      OIDC_CLIENT_SECRET: ${OIDC_CLIENT_SECRET}
      GATEWAY_JWT_SECRET: ${GATEWAY_JWT_SECRET}
      GATEWAY_POSTGRES_URL: postgres://gw:pw@postgres/gateway
      # AWS credentials: in production, omit these and use an instance
      # role. For local Compose testing, pass through your own:
      AWS_ACCESS_KEY_ID: ${AWS_ACCESS_KEY_ID}
      AWS_SECRET_ACCESS_KEY: ${AWS_SECRET_ACCESS_KEY}
      AWS_SESSION_TOKEN: ${AWS_SESSION_TOKEN}
    depends_on:
      postgres:
        condition: service_healthy
  postgres:
    image: postgres:16-alpine
    environment: { POSTGRES_USER: gw, POSTGRES_PASSWORD: pw, POSTGRES_DB: gateway }
    healthcheck:
      test: ["CMD-SHELL", "pg_isready -U gw"]
      interval: 5s
    volumes: ["pgdata:/var/lib/postgresql/data"]
volumes: { pgdata: }
```

When the gateway starts on a fresh database, you should see these lines on stderr in order, with a startup banner between the migration and listening lines:

```text theme={null}
{"ts":"2026-06-10T17:03:21.114Z","evt":"config.load","path":"/etc/claude/gateway.yaml","sha256":"…"}
[gateway] 2026-06-10T17:03:21.395Z info waiting for migration lock (another replica may be migrating; check pg_locks for key 6775156 if this persists)
[gateway] 2026-06-10T17:03:21.408Z info migration 1 applied
…
[gateway] 2026-06-10T17:03:21.431Z info migration 8 applied
[gateway] 2026-06-10T17:03:21.512Z info claude gateway listening on http://0.0.0.0:8080
```

With this config, the gateway serves any client address. To limit which addresses it serves, set [`access_control`](/docs/en/claude-apps-gateway-config#http-tuning).

If boot exits before the `claude gateway listening on` line, the last line of stderr names the problem. See [Boot and database errors](/docs/en/claude-apps-gateway-deploy#boot-and-database-errors) for fixes.

If you already have a TLS-terminating ingress, skip Compose and run the binary directly with `claude gateway --config gateway.yaml`. Set `public_url` to the ingress origin and bind `listen` to a loopback or cluster-internal address.

**5. Verify the auth surface**

Three checks confirm the gateway can authenticate a real user before you share it with a developer.

The examples use the gateway's public URL. For the local Compose setup without an ingress, make these changes:

* Set `public_url: http://localhost:8080` in `gateway.yaml` and restart the gateway. The third check's links come from this value.
* Add `http://localhost:8080/oauth/callback` as a second redirect URI on the OAuth client from step 1
* Substitute `http://localhost:8080` in the first two checks

In Windows PowerShell, run `curl.exe`; the bare `curl` is an alias for `Invoke-WebRequest` and rejects these flags.

First, fetch the discovery document, which confirms the gateway is up, the config is valid, and all boot checks passed:

```bash theme={null}
curl -s https://claude-gateway.internal.example.com/.well-known/oauth-authorization-server | jq
```

```json theme={null}
{
  "issuer": "https://claude-gateway.internal.example.com",
  "device_authorization_endpoint": "…/oauth/device_authorization",
  "token_endpoint": "…/oauth/token",
  "grant_types_supported": ["urn:ietf:params:oauth:grant-type:device_code", "refresh_token"]
}
```

The response includes additional fields, such as `response_types_supported` and `scopes_supported`.

Second, request a device authorization, which confirms the device sign-in flow works and Postgres is reachable and writable:

```bash theme={null}
curl -s -X POST https://claude-gateway.internal.example.com/oauth/device_authorization | jq
```

```json theme={null}
{
  "device_code": "…",
  "user_code": "WDJB-MJHT",
  "verification_uri": "https://claude-gateway.internal.example.com/device",
  "verification_uri_complete": "https://claude-gateway.internal.example.com/device?user_code=WDJB-MJHT",
  "expires_in": 600,
  "interval": 5
}
```

Third, test the browser leg by opening `verification_uri_complete` in a browser and confirming the code. You should be redirected to your IdP's sign-in page, and after signing in, land back on the gateway with a signed-in confirmation.

Use the first failing check to locate the problem:

* **First check fails**: boot didn't complete; check stderr
* **Second check fails**: Postgres isn't reachable from the gateway or the role can't write; check the connection string and grants
* **Third check doesn't reach the IdP**: check that the IdP's redirect URI matches `https://<gateway>/oauth/callback` exactly
* **Third check reaches the IdP but bounces back with an error**: read the gateway's audit log for the reason, such as `email domain not allowed`

**6. Log a developer in**

On a developer machine, add the three keys from [Set the gateway URL](#set-the-gateway-url) to the [managed settings file](/docs/en/managed-settings#delivery-mechanisms), with `forceLoginGatewayUrl` set to your gateway's `public_url` value. Then run `/login` in a Claude Code session, press Enter on the **Cloud gateway** screen, and complete the browser sign-in.

Send a prompt to test the upstream, because Amazon Bedrock and Google Cloud's Agent Platform instance credentials resolve on the first request.

## Connect developers

Developers connect from their own laptops with one browser sign-in, using their corporate work account. They don't need a claude.ai account, an API key, or a subscription, because requests to the model go through the gateway using the organization's upstream credential.

The CLI fingerprints the gateway's TLS leaf certificate on first connect and pins it per hostname. It checks that pin again during sign-in, on silent session refreshes, and on managed-settings fetches, while inference requests use standard TLS validation without the pin. Requests routed through an HTTPS proxy skip the pin check, so add the gateway host to `NO_PROXY` to keep them direct.

Publish the expected SHA-256 fingerprint alongside the gateway URL so developers have something to compare against. The `/login` prompt shows the first 16 characters of the fingerprint as lowercase hexadecimal with no colons. To print the full fingerprint in that form from the certificate file, run:

```bash theme={null}
openssl x509 -noout -fingerprint -sha256 -in cert.pem | cut -d= -f2 | tr -d : | tr 'A-F' 'a-f'
```

Before you rotate or renew the certificate, publish the new fingerprint beside the current one. After the certificate changes, developers signed in through `/login` must run `/login` again and accept the trust prompt. If your gateway policy includes [settings that need approval](/docs/en/server-managed-settings#security-approval-dialogs), the developer also [sees that approval dialog again](/docs/en/server-managed-settings#approval-memory) after accepting the new certificate.

Once the developer signs in, the [model picker](/docs/en/model-config) shows the models in their `availableModels` allowlist. Managed settings apply at startup and refresh hourly, and telemetry routes to your collector.

Sessions refresh silently before `ttl_hours` expiry. When a refresh fails after IdP deprovisioning, Claude Code prompts the developer to log in again.

### Set the gateway URL

Three keys go in the per-OS [managed settings file](/docs/en/managed-settings#delivery-mechanisms) you deploy via MDM or directly on disk. For a machine with no managed settings, see [Set the gateway URL in user settings](#set-the-gateway-url-in-user-settings) instead. `forceLoginMethod` and `forceLoginGatewayUrl` open `/login` directly on the **Cloud gateway** screen with the URL filled in, and `parentSettingsBehavior: "merge"` lets Claude Desktop deliver the gateway's egress allowlist to the Claude Code sessions it launches, explained in [Deliver policy to Claude Desktop sessions](#deliver-policy-to-claude-desktop-sessions):

```json theme={null}
{
  "forceLoginMethod": "gateway",
  "forceLoginGatewayUrl": "https://claude-gateway.internal.example.com",
  "parentSettingsBehavior": "merge"
}
```

The developer presses Enter to connect. The [first-connect TLS fingerprint prompt](#connect-developers) still appears. Once the file is on a machine, a developer who hasn't completed the gateway sign-in sees one of the messages described under [Administrator policy requires a Cloud gateway sign-in](/docs/en/errors#administrator-policy-requires-a-cloud-gateway-sign-in). Developers who select a cloud provider through an environment variable such as `CLAUDE_CODE_USE_BEDROCK` don't need the gateway sign-in.

The terminal's login picker has no gateway option, and in managed settings `forceLoginMethod` alone, without a URL, leaves the developer at a "Contact your IT administrator" message. The login keys belong in the file you push to machines, because the gateway's `managed.policies[].cli` block only reaches clients that are already connected.

#### Set the gateway URL in user settings

On machines with no managed settings, have each developer add `forceLoginMethod` and `forceLoginGatewayUrl` to their own user settings file, `~/.claude/settings.json`. This requires Claude Code v2.1.295 or later on the developer machine. This example names a gateway at `claude-gateway.internal.example.com`:

```json theme={null}
{
  "forceLoginMethod": "gateway",
  "forceLoginGatewayUrl": "https://claude-gateway.internal.example.com"
}
```

When the developer runs `/login` at the Claude Code prompt, the **Cloud gateway** screen opens on that address and they press Enter to connect. The [first-connect TLS fingerprint prompt](#connect-developers) still appears.

These limits apply to keys set in user settings:

* **User settings only**: Claude Code reads the two keys from `~/.claude/settings.json`, not from a project's `.claude/settings.json` or `.claude/settings.local.json`.
* **Managed settings turn them off**: once an administrator's settings reach the machine through a managed settings file, a macOS plist or Windows HKLM policy, or a [policy helper](/docs/en/settings-reference#policyhelper), Claude Code ignores a gateway named in user settings.

### Allow a gateway on public address space you own

Some organizations number their internal network from a public IPv4 block they own, such as a carrier's own address space or a legacy `/8`, so their gateway has no private address. List those blocks in the `gatewayInternalNetworks` managed setting. `/login` then accepts a gateway inside a listed block when the developer's machine connects to it from an address inside the same block. This requires Claude Code v2.1.268 or later on the developer machine; earlier versions ignore the key and apply the private-address rule.

> [!WARNING]
>
> `gatewayInternalNetworks` is for internal networks that happen to be numbered from public address space. It doesn't make it safe to expose a gateway to the internet: a trusted gateway can push settings that run commands on developer machines.
>
> Keep the gateway unreachable from outside your network with your firewall or load balancer rules. Set the gateway's [`access_control.allow_cidrs`](/docs/en/claude-apps-gateway-config#http-tuning) to the same blocks you declare here. If a load balancer or ingress [belongs in `listen.trusted_proxies`](/docs/en/claude-apps-gateway-config#listen), list it there as well, because the gateway otherwise matches `allow_cidrs` against the frontend's own address rather than the developer's.

Add the key to the same managed settings source as the login keys: the managed settings file, MDM profile, or registry policy. Claude Code ignores it in user, project, and server-managed settings.

This example declares one block. Replace `203.0.113.0/24` with your own block. It is a documentation range, and Claude Code refuses those.

```json theme={null}
{
  "gatewayInternalNetworks": ["203.0.113.0/24"]
}
```

Claude Code validates the list at `/login` before it contacts any gateway:

* Each entry is an IPv4 block written as its first address and a prefix from `/8` to `/32`.
* The list holds at most four blocks, and no two overlap.
* No block overlaps private address space: `10.0.0.0/8`, `172.16.0.0/12`, `192.168.0.0/16`, `127.0.0.0/8`, `169.254.0.0/16`, and `100.64.0.0/10`. `/login` already accepts a gateway there without this key.
* No block overlaps space that is never an organization's network: `198.18.0.0/15` and `192.0.0.0/24`, which VPN and NAT64 clients hold as local addresses; the documentation ranges `192.0.2.0/24`, `198.51.100.0/24`, and `203.0.113.0/24`; and the reserved ranges `0.0.0.0/8`, `192.88.99.0/24`, and multicast `224.0.0.0/4`. You can declare blocks inside `240.0.0.0/4`, which some large networks use as internal unicast space.

Blocks from `managed-settings.json` and its `managed-settings.d/` drop-in files combine into one list, and these limits apply to the combined list. To narrow a block, replace its entry rather than add a second, overlapping one in a drop-in; `/login` refuses the overlap.

If an entry breaks a rule, or the value isn't a list of strings, Claude Code refuses new gateway sign-ins on that machine. Try the value on one machine before you deploy it. Claude Code also lists a wrongly typed value among the [invalid managed settings it reports](/docs/en/managed-settings#keys-that-fail-closed).

With a valid list, `/login` applies three checks to a gateway whose address is inside a listed block:

* Every address the gateway's hostname resolves to is inside that one block. Claude Code refuses a name that also has records outside it, private and IPv6 addresses included.
* The developer's machine connects from inside the same block. Claude Code refuses a machine behind NAT, inside a container or WSL2, or on a VPN whose address pool sits outside the block, and names the address the machine connected from.
* The connection is direct. If `HTTPS_PROXY` applies to the gateway host, `/login` refuses and names the `NO_PROXY` entry to add.

When all three pass, the [trust prompt](#connect-developers) adds a line naming the machine's address, the gateway's address, and the declared block that contains both.

The key changes nothing for other gateways: sign-in to one on a private address works as before, and sign-in to one on a public address outside every listed block is refused as before.

A declared block narrows who can sign in but doesn't prove where a machine is, so declare only address space your organization controls. A block shared with other tenants, such as a cloud provider's public range, lets anyone in it pass the same check.

### Send a short-lived token in an extra header

If a proxy in front of your gateway requires a short-lived token in an extra header, set the [`customHeadersHelper`](/docs/en/settings-reference#customheadershelper) settings key to a script that prints the header. Claude Code [reruns the script](/docs/en/settings-reference#when-the-customheadershelper-command-reruns) to refresh the token. Requires Claude Code v2.1.341 or later on the developer machine.

With this setup, Claude Code sends the header when it signs in, renews the sign-in, fetches settings, or calls a model. If a developer selects a cloud provider such as Amazon Bedrock, that provider also receives the header. Claude Desktop sessions [connected through `bootstrapUrl`](#connect-claude-desktop) don't send the header, so a proxy that requires it blocks them.

**1. Write the script**

On each developer machine, install an executable script that prints the header as JSON.

This example prints an `X-Workspace-Token` header, with `get-workspace-token` in place of the command that issues your token:

```bash /usr/local/bin/gateway-headers.sh theme={null}
#!/bin/sh
token=$(get-workspace-token) || exit 1
printf '{"X-Workspace-Token": "%s"}\n' "$token"
```

**2. Add the script to managed settings**

To send the header at sign-in, add the `customHeadersHelper` key to each [managed settings](/docs/en/managed-settings) file, macOS profile, or registry policy where you [set the gateway URL](#set-the-gateway-url):

```json managed-settings.json theme={null}
{
  "forceLoginMethod": "gateway",
  "forceLoginGatewayUrl": "https://claude-gateway.internal.example.com",
  "parentSettingsBehavior": "merge",
  "customHeadersHelper": "/usr/local/bin/gateway-headers.sh"
}
```

**3. Exempt the browser sign-in and telemetry paths**

To keep browser sign-in and telemetry working, have your proxy accept these requests without the header:

* The browser's sign-in requests to `/device`, `/device/deny`, and `/oauth/callback`
* [Telemetry exports](/docs/en/claude-apps-gateway-config#telemetry) to `/v1/metrics`, `/v1/logs`, and `/v1/traces`

**4. Check the setup**

To confirm that your proxy accepts the header, run `/login` on a developer machine and send a prompt. If the proxy rejects a request, check the exempt paths and [whether the script failed](/docs/en/settings-reference#when-the-customheadershelper-command-fails).

### Deliver policy to Claude Desktop sessions

Claude Desktop runs its tabs on embedded Claude Code sessions and sends their model requests through the gateway. It passes policy to each of those sessions, built from the configuration the gateway serves it at `/user/bootstrap`. That configuration holds the model allowlist, disabled tools, and egress allowlist derived from the matched policy's `cli` or `code` block, plus the [`desktop` overlay](/docs/en/claude-apps-gateway-config#claude-desktop-overlay).

The block's other keys, such as hooks, `env`, and scoped permission rules like `Bash(npm *)`, reach clients that sign in through `/login`. Under `code`, they also reach the Code tab's session when the [conditions for the Code tab](/docs/en/claude-apps-gateway-config#apply-code-settings-in-the-code-tab) hold. They don't reach Cowork or Chat sessions.

#### Which machines need the opt-in

Machines that only run Claude Desktop need the `parentSettingsBehavior: "merge"` opt-in. Parent settings are the settings that an app, such as Claude Desktop, passes when it starts Claude Code. Without the opt-in, Claude Code [can ignore parent settings](/docs/en/managed-settings#let-an-embedding-host-add-policy) when an [admin source](/docs/en/managed-settings#how-claude-code-combines-managed-sources) supplies the machine's managed settings.

If Claude Code ignores parent settings, the effects include:

* A Code tab session under a [`cli` policy](/docs/en/claude-apps-gateway-config#choose-cli-or-code) loses the [egress allowlist](/docs/en/claude-apps-gateway-config#claude-desktop-overlay). With the opt-in, the allowlist limits shell commands where the [sandbox](/docs/en/sandboxing) runs. For `WebFetch`, it allows listed hosts and doesn't block others.
* Plugins already installed from user-added marketplaces can keep loading after you turn those marketplaces off in Claude Desktop's managed configuration.

On a machine with client-side managed settings, the opt-in depends on the session type:

* **Cowork sessions, and Code tab sessions under a [`cli` policy](/docs/en/claude-apps-gateway-config#choose-cli-or-code)**: set the opt-in. For a Code tab session over SSH, set it on the remote host.
* **Sessions that developers sign in to through `/login`**: each one fetches its policy from the gateway without the opt-in.

Fleets whose [`policyHelper`](/docs/en/settings-reference#policyhelper) supplies managed settings can't use the opt-in: Claude Code doesn't merge parent settings on those fleets.

#### Set the opt-in

Deploy the managed settings snippet from [Set the gateway URL](#set-the-gateway-url), mirror it to any client-side source that outranks the file, then verify.

**1. Deploy the opt-in in the managed settings file**

The [snippet above](#set-the-gateway-url) already includes `parentSettingsBehavior: "merge"`, so the file you push to machines carries it.

**2. Mirror the snippet to any source that outranks the file**

Claude Code reads `parentSettingsBehavior` only from the [selected source](/docs/en/managed-settings#which-managed-source-claude-code-uses). Adding any policy key to a source can make that source the selected one, so in a client-side source, mirror the whole snippet rather than `parentSettingsBehavior` alone. [Client-side managed settings](/docs/en/claude-apps-gateway-config#client-side-managed-settings) covers fleets that deliver policy through Group Policy or configuration profiles. A managed-preferences plist on macOS or an HKLM policy on Windows outranks the `managed-settings.json` file, and the gateway's own remote managed settings outrank both, so on machines that sign in to the gateway, also set `parentSettingsBehavior` in the gateway policy's [`cli` or `code` block](/docs/en/claude-apps-gateway-config#managed).

**3. Check which source is selected**

On a machine that only runs Claude Desktop, call the Agent SDK's [`resolveSettings()`](/docs/en/agent-sdk/typescript#resolvesettings) and read `policyOrigin` on the `managed` entry in its `sources` list. The value names the selected client-side source, `plist`, `hklm`, or `file`, which is the source that must carry the snippet.

Cowork and Chat sessions don't fetch the gateway policy, so the gateway's block isn't the selected source for them.

A Code tab session fetches it when the policy's settings are under `code` and the [conditions for the Code tab](/docs/en/claude-apps-gateway-config#apply-code-settings-in-the-code-tab) hold. The gateway's `code` settings are then the selected source for that session.

### Restrict parent settings

Once you deploy `parentSettingsBehavior: "merge"`, any host process that launches Claude Code can supply parent settings, not only Claude Desktop but also an Agent SDK application or an IDE extension.

Claude Code filters parent settings against an allowlist of restrictive keys, but some allowed keys can grant access rather than restrict it. Unless you set the `allowManaged*Only` locks, permission allow rules and sandbox allowlists supplied by the host still apply. Your policy's deny and ask rules stay in force either way; [they're evaluated before any allow rule](/docs/en/permissions#manage-permissions).

Claude Code forwards parent-supplied [`sandbox.credentials`](/docs/en/settings-reference#sandbox-credentials) entries in stripped form:

* **`deny` entries**: forwarded with only their `path` or `name` and the mode.
* **File entries with [`mode: mask`](/docs/en/sandboxing#mask-credential-files)**: forwarded sentinel-only, as a whole-file mask whose `injectHosts` is the empty list, so the proxy never substitutes the real value for a parent-supplied entry on any platform. All structured-masking fields are dropped too, so a parent-supplied extract pattern can't displace a stricter mask another source sets for the same path.
* **`envVars` entries with `mode: mask`**: not forwarded. `deny` is the only restriction the parent channel can express through `envVars` entries.
* **[`awsPairs` and `sigv4`](/docs/en/sandboxing#re-sign-aws-requests)**: forwarded restriction-only. From `sigv4`, only `deny` values are kept, and a parent that defines a `sigv4` block at all pins all three request forms, `streaming`, `presigned`, and `sigv4a`, to `deny`. An `awsPairs` pair is never forwarded in a form that can re-sign; a pair that names one of the conventional AWS variables is replaced by an inert entry that keeps the automatic pairing of `AWS_ACCESS_KEY_ID`, `AWS_SECRET_ACCESS_KEY`, and `AWS_SESSION_TOKEN` suppressed.

#### Deploy the locks

To keep parent settings as close to restriction-only as the filter supports, add all five `allowManaged*Only` locks, and the allowlists they govern, to the same sources as the merge opt-in:

```json theme={null}
{
  "forceLoginMethod": "gateway",
  "forceLoginGatewayUrl": "https://claude-gateway.internal.example.com",
  "parentSettingsBehavior": "merge",
  "allowManagedPermissionRulesOnly": true,
  "allowManagedMcpServersOnly": true,
  "allowManagedHooksOnly": true,
  "allowedMcpServers": [{ "serverUrl": "https://mcp.internal.example.com/*" }],
  "sandbox": {
    "network": {
      "allowManagedDomainsOnly": true,
      "allowedDomains": ["github.com", "*.npmjs.org"]
    },
    "filesystem": {
      "allowManagedReadPathsOnly": true,
      "denyRead": ["~/"],
      "allowRead": ["~/projects"]
    }
  }
}
```

If you use an OS policy, such as an HKLM registry policy or a managed-preferences plist, put the whole snippet in both the policy and this file. By default, the policy [replaces the file for most keys](/docs/en/managed-settings#how-claude-code-combines-managed-sources). On Windows, Claude Code can use the file when it can't read the registry.

Mirror the locks, the allowlists, and the merge opt-in into your gateway policy's [`cli` or `code` key](/docs/en/claude-apps-gateway-config#choose-cli-or-code) too. For most keys, a client signed in to the gateway uses the gateway's remote managed settings over both the OS policy and the file. Keep this file deployed for clients that don't connect.

#### Lock behavior across sources

Setting one lock doesn't restrict the others; each key is documented in the [settings reference](/docs/en/settings-reference#all-settings).

From an admin source below the winner, the two sandbox locks still apply, and `allowManagedPermissionRulesOnly` still blocks parent-supplied allow rules and `additionalDirectories`. On Claude Code v2.1.273 or later, the MCP server lock also applies from a source below the winner, and while it is on, the managed `allowedMcpServers` list comes from the highest-priority admin source that sets one.

The hooks lock and `allowManagedPermissionRulesOnly`'s effect on the developer's own rules need the winning source by default; under the `managedSourcesBehavior` merge opt-in in [how Claude Code combines managed sources](/docs/en/managed-settings#how-claude-code-combines-managed-sources), Claude Code applies the strictest value any source sets for every lock. On [`policyHelper`](/docs/en/settings-reference#policyhelper) fleets, Claude Code reads the locks from the helper's output alone.

Include your organization's allowlists next to the locks:

* **Network domains**: locking with an empty managed domain list blocks all sandboxed outbound traffic.
* **MCP servers**: the lock blocks servers only when a managed source or the parent-supplied settings include an `allowedMcpServers` list.
* **Read paths**: `allowRead` entries only re-allow paths that are otherwise denied, such as by a managed `denyRead` or the list of [credentials hidden by default](/docs/en/sandbox-reference#credentials-hidden-by-default).

#### Settings the locks don't cover

These parent-supplied settings pass the filter even with all five locks set:

* **`forceLoginOrgUUID`**: Claude Code honors a parent-supplied value when the managed settings it applies don't set an org UUID. Gateway sign-in doesn't check this key. An org UUID in the managed settings Claude Code applies blocks the parent's value and is the org UUID Claude Code enforces. If your fleet pins an Anthropic organization, see [Which managed source supplies login keys](/docs/en/managed-settings#which-managed-source-supplies-login-keys) for where to set `forceLoginOrgUUID`.
* **`allowedMcpServers`**: Claude Code honors a parent-supplied allowlist when no admin list is in force. `allowManagedMcpServersOnly` doesn't block it, because the lock enforces whichever list wins as the managed value, including a parent-supplied one when no admin source supplies a list. A list in the highest-priority admin source blocks the parent's and is the list Claude Code enforces, so set `allowedMcpServers` there, next to the lock. Before v2.1.223, a value for either key in any admin source blocked the parent's.
* **`availableModels`**: Claude Code honors a parent-supplied model list when the winning managed source doesn't set one. If your fleet restricts models, set `availableModels` in the winning source.
* **`allowedProviders`**: Claude Code honors a parent-supplied API provider allowlist when the winning managed source doesn't set one. If your fleet restricts which API providers developers can use, set `allowedProviders` in the winning source. Requires Claude Code v2.1.285 or later.
* **`strictKnownMarketplaces`**: Claude Code honors a parent-supplied plugin marketplace allowlist when the winning managed source doesn't set one. Claude Desktop 2.16120.0 or later sends one when its managed configuration turns user-added plugin marketplaces off. If your fleet restricts marketplaces, set `strictKnownMarketplaces` in the winning source. Requires Claude Code v2.1.282 or later.
* **`blockedMarketplaces`**: a parent-supplied marketplace blocklist passes and adds to any blocklist that a managed source sets, since a blocklist can only restrict further. Requires Claude Code v2.1.282 or later.
* **`strictPluginOnlyCustomization`**: this key passes the filter regardless of any lock, and it makes Claude Code ignore the developer's own customization, including protective hooks. No lock blocks it.

If you set `managedSourcesBehavior` to `"merge"`, check [which source's value applies for each kind of key](/docs/en/settings-reference#managedsourcesbehavior).

#### How hook and skill keys in parent settings take effect

Keys your application passes in the Agent SDK's [`managedSettings`](/docs/en/agent-sdk/typescript#options) option are parent settings. On a machine where an administrator deploys managed settings, Claude Code can ignore parent settings unless the administrator [lets an embedding host add policy](/docs/en/managed-settings#let-an-embedding-host-add-policy).

If you pass [`disableAllHooks: true`](/docs/en/settings-reference#disableallhooks) in `managedSettings`:

* **Stop**: user, project, and local hooks, plus hooks declared in agent frontmatter or in the SDK's [`settings` option](/docs/en/agent-sdk/typescript#options).
* **Keep running**: your application's [SDK hook callbacks](/docs/en/agent-sdk/hooks) and an administrator's hooks from managed settings. Your application can't turn the administrator's hooks off.

| What you pass | What happens |
| :- | :- |
| `hooks`, or `allowedHttpHookUrls` or `httpHookAllowedEnvVars` with entries | Claude Code ignores the key. Use the SDK `settings` option instead. |
| `allowedHttpHookUrls: []` | Takes effect unless the administrator defines `hooks` or enables a plugin. No HTTP hook runs, except for URLs another settings source lists. |
| `httpHookAllowedEnvVars: []` | Takes effect unless the administrator defines `hooks` or enables a plugin. HTTP hook headers can include only environment variables another settings source lists. |
| [`disableSkillShellExecution: true`](/docs/en/settings-reference#disableskillshellexecution) | Takes effect. |

Passing these keys in `managedSettings` requires Claude Code v2.1.309 or later, or TypeScript Agent SDK v0.3.309 or later.

### Connect Claude Desktop

[Claude Desktop](/docs/en/desktop) connects to the same gateway through a different MDM key: set `bootstrapUrl` in Claude Desktop's [managed configuration](https://claude.com/docs/third-party/claude-desktop/configuration) to `<listen.public_url>/user/bootstrap`, and opt the user's policy in with a `desktop` key. [Claude Desktop overlay](/docs/en/claude-apps-gateway-config#claude-desktop-overlay) covers both halves. Requires Claude Code v2.1.203 or later on the gateway server. Once connected, Claude Desktop sends model requests from every enabled tab through the gateway.

Claude Desktop signs the developer in through the gateway's identity provider with the same browser SSO step, then fetches its configuration from the gateway. Model access follows the same [per-group rules](/docs/en/claude-apps-gateway-config#managed) as the CLI. A developer who uses both the CLI and Claude Desktop signs in to each separately.

### CI pipelines and remote machines

Configure CI jobs against your provider directly, because gateway sign-in runs a browser device flow that a developer must approve. Deploy `forceLoginMethod` and `forceLoginGatewayUrl` to developer machines and leave them off CI runners. On a machine whose managed settings set them, a session that authenticates with `ANTHROPIC_API_KEY`, `ANTHROPIC_AUTH_TOKEN`, or `apiKeyHelper` [exits at startup](/docs/en/errors#administrator-policy-requires-a-cloud-gateway-sign-in).

Once a developer has signed in, Claude Code sessions that start afterward and read the same [stored credentials](/docs/en/authentication#credential-management) use the gateway session, including `claude -p` runs and Agent SDK sessions. Claude Code applies the [gateway policy](/docs/en/claude-apps-gateway-config#managed) to each of them. Credentials are kept per operating system account and `CLAUDE_CONFIG_DIR` directory.

The device flow separates the polling CLI from the approving browser, so a remote development box with no display still works: the developer runs `/login` over SSH on the remote machine and opens the verification link in the browser on their laptop.

### What's enforced on developers

The following controls apply to sessions signed in through `/login`. The embedded sessions Claude Desktop launches get their policy as described in [Deliver policy to Claude Desktop sessions](#deliver-policy-to-claude-desktop-sessions), and the telemetry bullet says where their exports go.

* **Model access**: requests for models the policy doesn't grant return 400, and the `/model` picker is filtered to the policy's `availableModels` allowlist. This includes the model a session starts on before the developer picks one; see [Start sessions on a model the policy allows](/docs/en/claude-apps-gateway-config#start-sessions-on-a-model-the-policy-allows).
* **Telemetry destination**: in sessions signed in through `/login`, the CLI sends its OTLP/HTTP exports to the gateway rather than to a locally set `OTEL_EXPORTER_OTLP_ENDPOINT`, unless a policy [names your collector as the endpoint](/docs/en/claude-apps-gateway-config#export-directly-to-your-collector). The gateway relays the exports it receives to the destinations in [`telemetry.forward_to`](/docs/en/claude-apps-gateway-config#telemetry).
  * In the embedded sessions [Claude Desktop launches](#connect-claude-desktop), the CLI sends its exports to the configured `OTEL_EXPORTER_OTLP_ENDPOINT`. The CLI attaches the gateway session token to those exports only when that endpoint points at the gateway itself.
  * With no destination configured for a signal, the gateway accepts and discards it.
  * If you already collect Claude Code telemetry directly, add your collector as a `forward_to` destination, or name it in a policy to skip the relay.
* **Credentials**: Claude Code authenticates model requests with the gateway token instead of [Anthropic profiles](/docs/en/authentication#anthropic-profiles-and-federation-credentials) or an earlier claude.ai login. For a configured `ANTHROPIC_API_KEY`, `ANTHROPIC_AUTH_TOKEN`, or `apiKeyHelper` credential, or an API key saved by an earlier Claude Console login, see [Administrator policy requires a Cloud gateway sign-in](/docs/en/errors#administrator-policy-requires-a-cloud-gateway-sign-in).
* **Managed settings**: the CLI applies the policy at the [managed settings tier](/docs/en/settings#settings-precedence) when it starts. It then applies changes on each hourly poll, apart from the [changes that apply only at the next launch](/docs/en/server-managed-settings#fetch-and-caching-behavior).
* **Startup with the gateway unreachable**: signed-in sessions exit at startup with an error.
* **Startup after the gateway ends the session**: see [Enforce fail-closed startup](/docs/en/server-managed-settings#enforce-fail-closed-startup) for the launches that open signed out of the gateway and the ones that exit when the gateway answers with a `401`.
* **Deprovisioning**: if the IdP refuses a disabled user's next refresh, their session expires within [`ttl_hours`](/docs/en/claude-apps-gateway-config#session).
* **Sign-out**: `/logout` deletes the gateway credential from the developer's machine.
  * When the gateway's discovery document advertises a `revocation_endpoint` on the gateway URL's own scheme, host, and port, `/logout` also sends the stored tokens to that endpoint so the gateway can end the session on its side. The request is best effort, so sign-out completes on the developer's machine whether or not the endpoint answers. The revocation requires Claude Code v2.1.275 or later on the developer's machine.
  * The gateway server in the `claude` binary advertises none, so a sign-out from it ends the session on the developer's machine only. To force sessions out server-side, see [JWT secret rotation](/docs/en/claude-apps-gateway-deploy#jwt-secret-rotation).

### What the organization can see

The organization's collector receives usage telemetry with the developer's identity, token counts, and model. The gateway doesn't log or store prompt or completion content. The organization [chooses for each destination](/docs/en/claude-apps-gateway-config#telemetry) whether to collect richer telemetry such as logs and traces, which can include prompts, responses, commands, and file paths.

## Availability and limitations

The table covers which Claude Code features work when developers connect through the gateway, and what the gateway server itself supports.

The gateway delivers the [`anthropic-beta`](https://platform.claude.com/docs/en/api/beta-headers) values the CLI sends to every upstream, so operators don't maintain a beta allowlist.

| Feature | Status | Notes |
| - | - | - |
| Inference forwarding to Amazon Bedrock, Claude Platform on AWS, Claude Models on Google Cloud (Anthropic managed), Google Cloud's Agent Platform, Microsoft Foundry, and the Anthropic API | Available | With per-upstream model translation and failover. Check the gateway version requirement before you add an [Amazon Bedrock Mantle](/docs/en/claude-apps-gateway-config#amazon-bedrock-mantle-endpoint), [Claude Platform on AWS](/docs/en/claude-apps-gateway-config#claude-platform-on-aws), or [Claude Models on Google Cloud (Anthropic managed)](/docs/en/claude-apps-gateway-config#claude-models-on-google-cloud-anthropic-managed) upstream. |
| 1M token context window | Available | Fable models, Sonnet 5 and later, Haiku 5.5, and Opus 4.7 and later run with the 1M window by default; see [Extended context](/docs/en/model-config#extended-context). The 1M default for the Fable and Opus models requires Claude Code v2.1.287 or later on the developer machine |
| Model access and managed settings by IdP group | Available | Model access is enforced server-side; managed settings are delivered per IdP group and applied by the CLI at the [managed settings tier](/docs/en/settings#settings-precedence) |
| Claude Desktop | Available with opt-in | Opt a policy in with a [`desktop` key](/docs/en/claude-apps-gateway-config#claude-desktop-overlay). Requires Claude Code v2.1.203 or later on the gateway server. |
| Telemetry fan-out (OTLP/HTTP) | Available | Identity-stamped per export; both protobuf and JSON encodings |
| OIDC identity providers | Available | Any OIDC-compliant IdP. See [Identity provider setup](/docs/en/claude-apps-gateway-deploy#identity-provider-setup) for per-IdP configuration |
| Per-user and per-group spend limits | Available | See [Spend limits](/docs/en/claude-apps-gateway-spend-limits) |
| Server-side web search | Not available | The CLI can't see which upstream provider the gateway routes to, so it can't verify web search support and disables WebSearch on gateway sessions |
| [Remote Control](/docs/en/remote-control) | Not available | The CLI shows [an error naming the gateway](/docs/en/errors#remote-control-requires-the-anthropic-api) |
| [`/design-sync`](/docs/en/commands#all-commands) | Not available | It needs claude.ai, which the CLI doesn't contact on gateway sessions |
| Features that need feature-flag fetching, such as `/import` and `claude import` | Not available | The CLI skips the flag fetch on gateway sessions. [Features that need feature-flag fetching](/docs/en/env-vars#features-that-need-feature-flag-fetching) lists what that turns off |
| Standard prompt caching | Available | The gateway forwards `cache_control` breakpoints to every upstream. [Where the cache lives](/docs/en/prompt-caching#where-the-cache-lives) covers which blocks the CLI marks |
| 1-hour cache TTL | Available with opt-in | The CLI uses the 5-minute TTL on gateway sessions by default. To request the 1-hour TTL, set it [in a policy](/docs/en/claude-apps-gateway-config#one-hour-prompt-cache). Set it only if your upstreams offer the 1-hour TTL for every model the gateway serves, because the request fails if an upstream rejects the TTL |
| Auto mode | Available | See [Auto mode on Bedrock, Agent Platform, or Foundry](/docs/en/permission-modes#enable-auto-mode-on-bedrock-agent-platform-or-foundry) for the supported models and the Claude Code versions that some of them need on the developer machine. Before v2.1.207, auto mode on gateway sessions required setting `CLAUDE_CODE_ENABLE_AUTO_MODE=1`, deliverable through the managed policy `env` block |
| Auto mode server-side checks | Available | The gateway forwards what the upstream needs to [check actions in auto mode](/docs/en/permission-modes#server-side-classifier-review) |
| First-party-only optimizations such as global cache scope and token-efficient tools | Not available | The CLI doesn't enable them on gateway sessions; see the beta-header note above |
| OTLP/gRPC | Not supported | OTLP over HTTP only |
| SAML, LDAP, and other non-OIDC auth | Not supported | OIDC only. Front with an OIDC bridge if needed |
| Multi-tenant (multiple OIDC issuers) | Not supported | One issuer per gateway. Run separate instances |
| Windows server | Not supported | Deploy on Linux. macOS for local development only |
| Helm chart | Not available | The gateway runs as a standard stateless Deployment; see the [deployment guide](/docs/en/claude-apps-gateway-deploy#kubernetes) |
| Admin UI | Spend limits only | In Claude Desktop 4.23118.0 or later [connected to the gateway](#connect-claude-desktop), members of [`admin.admin_groups`](/docs/en/claude-apps-gateway-config#admin) can manage spend limits. Other configuration is the YAML file; redeploy to change it |

## Next steps

To go beyond the quickstart's minimal config, try these next:

* Expand `gateway.yaml` beyond the minimal config, for example to add per-group RBAC, multi-upstream failover, or telemetry destinations. The [configuration reference](/docs/en/claude-apps-gateway-config) covers every option.
* Move from Compose to a production deployment on Kubernetes or Cloud Run, set up your IdP properly, and review the security model. The [deployment and operations guide](/docs/en/claude-apps-gateway-deploy) covers per-IdP setup, container image requirements, health probes, and troubleshooting.
* Put spend caps on individual developers or groups. [Spend limits](/docs/en/claude-apps-gateway-spend-limits) covers the admin API and how enforcement works.
* For a complete worked example on AWS, with ECS Fargate or EKS, Amazon RDS, and Secrets Manager, see [Deploy on AWS](/docs/en/claude-apps-gateway-on-aws).
* For a complete worked example on Google Cloud, with Cloud Run, Cloud SQL, and Secret Manager, see [Deploy on Google Cloud](/docs/en/claude-apps-gateway-on-gcp).