# Claude apps gateway configuration
Source: https://code.claude.com/docs/en/claude-apps-gateway-config

Reference for every gateway.yaml option: listener and TLS, OIDC, session, Postgres store, Amazon Bedrock, Claude Platform on AWS, Google Cloud's Agent Platform, and Microsoft Foundry upstreams, model routing, managed policies, and telemetry.

A Claude apps gateway deployment is configured by one YAML file, conventionally `gateway.yaml`. The file defines everything the gateway does: where it listens, how developers sign in, where inference goes, and which policies and telemetry apply. This page is the reference for every option in that file.

To write your first `gateway.yaml` file, start from the [quickstart](/docs/en/claude-apps-gateway#quickstart). To host the gateway on Kubernetes, Cloud Run, or your own platform, see the [deployment guide](/docs/en/claude-apps-gateway-deploy). The gateway reads the file once, at startup, with `claude gateway --config /path/to/gateway.yaml`.

## File structure

A `gateway.yaml` file has five [required sections](#required-sections):

* [`listen`](#listen): bind address, public URL, TLS termination
* [`oidc`](#oidc): your identity provider (IdP), including issuer, client, claim mapping, and who may sign in
* [`session`](#session): the bearer tokens the gateway mints, with secret and lifetime
* [`store`](#store): PostgreSQL, for device grants and rate-limit counters
* [`upstreams`](#upstreams): where inference goes, whether Anthropic, Amazon Bedrock, Claude Platform on AWS, Claude Models on Google Cloud (Anthropic managed), Google Cloud's Agent Platform, or Microsoft Foundry

Every other section is [optional](#optional-sections), and an omitted section takes its defaults:

* [`login_notice`](#login_notice): a notice developers see when they sign in
* [`admin`](#admin): Admin API auth and retention for spend limits
* [`enforcement`](#enforcement): spend-limit fail-open or fail-closed behavior
* [`pricing`](#pricing): contracted rates and a multiplier for the spend meter and for the cost figures developers see
* [`models`](#models) and `auto_include_builtin_models`: admin-curated model list and per-upstream IDs
* [`managed`](#managed): managed settings policies by IdP group
* [`telemetry`](#telemetry): OTLP forwarding to your observability stack
* [`access_control`, `limits`, `timeouts`, `rate_limits`](#http-tuning): IP allow/deny, request size caps, upstream time-to-first-byte, and per-IP sign-in limits
* [`load_test_mode`](#load_test_mode): load testing the gateway without calling a model provider

## Secret expansion

Don't write secrets such as `client_secret`, `jwt_secret`, or `postgres_url` directly in `gateway.yaml`.

Use one of these forms to reference an environment variable or a file, which the gateway resolves at boot:

| Form | Resolves to | Use for |
| - | - | - |
| `${VAR}` | The environment variable `VAR`. Boot fails if undefined. | Container environment variables, AWS Secrets Manager via env injection |
| `${file:/path}` | Contents of the file at that absolute path, trimmed. The reference must be the field's entire value: unlike `${VAR}`, it isn't expanded inside a longer string, so for a database password set `store.password` rather than embedding it in `postgres_url`. | Kubernetes Secret volume mounts, Vault Agent, SOPS |

## Required sections

Every `gateway.yaml` file needs these five sections.

### `listen`

The `listen` block controls where the gateway serves: the bind address and port, the externally visible origin, and optional TLS termination.

| Field | Required | Description |
| - | - | - |
| `host` | No | Bind address. Default `0.0.0.0`. |
| `port` | No | Bind port. Default `8080`. |
| `public_url` | Unless `host` is loopback | The externally visible `https://` origin, used to build the IdP `redirect_uri` and discovery metadata. Boot fails without it when `host` isn't a loopback address, because the gateway doesn't derive its own origin from client-spoofable `X-Forwarded-*` headers. Also required to enable [telemetry](#telemetry). |
| `tls.cert` / `tls.key` | No | PEM paths if the gateway terminates TLS itself |
| `trusted_proxies` | No | CIDRs or IPs of the frontends to trust. When set, the gateway trusts `X-Forwarded-For` only from these peers and records the real client IP for per-IP rate limiting and audit. |

List a frontend in `trusted_proxies` only if the last `X-Forwarded-For` entry that it passes on is one that no developer wrote. List no address or range that developers connect from. A frontend that appends the address of each connection it receives qualifies. One that passes the header on as developers send it doesn't.

If a proxy appends a port to an IPv6 address without brackets, turn off its port option. The gateway may read that `X-Forwarded-For` entry as a different address or not read it at all.

### `oidc`

The `oidc` block connects the gateway to your identity provider (IdP) over OpenID Connect (OIDC) and decides who can sign in. For what to register on the IdP side, see [Identity provider setup](/docs/en/claude-apps-gateway-deploy#identity-provider-setup).

| Field | Required | Description |
| - | - | - |
| `issuer` | Yes | OIDC discovery base. Must serve discovery at `/.well-known/openid-configuration`. Use HTTPS in production; the gateway accepts an `http://` issuer. A loopback issuer such as `http://localhost:8081` is rejected by the [SSRF guard](/docs/en/claude-apps-gateway-deploy#ssrf-guard) unless `CLAUDE_GATEWAY_ALLOW_LOOPBACK=1` is set in the gateway's environment. |
| `client_id` | Yes | From your OAuth client registration |
| `client_secret` | Unless `token_endpoint_auth_method` is `private_key_jwt` | From your OAuth client registration. Leave it out when you use [certificate client authentication](#certificate-client-authentication). |
| `allowed_email_domains` | No | Reject id_tokens whose email isn't in one of these domains, case-insensitive. Defense-in-depth against multi-tenant IdP misconfiguration. Independent of this setting, an id_token whose `email_verified` claim is explicitly `false` is rejected. |
| `allowed_groups` | No | Restrict sign-in to members of these IdP groups. Requires the IdP to emit groups. Matching is exact and case-sensitive. To allow members of a nested group, list the nested group here or configure the IdP to emit flattened membership. |
| `groups_claim` | No | Which id_token claim carries group membership. Default `groups`. Microsoft Entra emits app roles under `roles`. Accepts a flat key or an RFC 6901 JSON Pointer such as `/resource_access/gateway/roles` for nested claims. |
| `groups_jsonpath` | No | [Read groups from a list of objects](#read-groups-from-a-list-of-objects) in the token, in place of `groups_claim`. Requires v2.1.331 or later on each gateway replica, because an older gateway fails to boot with the key. |
| `google_groups` | No | Look up the signed-in user's groups through the Google Workspace Admin SDK Directory API, because Google's id_token carries no groups claim. Set `service_account_json_path` to a service-account key file with domain-wide delegation on the `https://www.googleapis.com/auth/admin.directory.group.readonly` scope, and `admin_email` to a Workspace administrator the service account impersonates; the Directory API requires a real admin subject. Each user's group email addresses become their groups claim, so `allowed_groups` and `managed.policies.match.groups` match on group emails. |
| `email_claim` | No | Which id_token claim carries the user's email. Default `email`. Some IdPs, such as ADFS, emit `upn` instead. Accepts a flat key, a JSON Pointer, or a list of fallback keys where the first present key is used. |
| `scopes` | No | Full override of the OIDC scopes the gateway requests. Default `[openid, profile, email, offline_access]`. Set when your IdP rejects scopes it doesn't recognize, or requires a custom scope to emit groups or email. Must include `openid`. Dropping `offline_access` disables refresh tokens, so developers re-run the browser login every `session.ttl_hours`. See [Identity provider setup](/docs/en/claude-apps-gateway-deploy#identity-provider-setup) for per-IdP scope recipes such as Google's refresh-token flow. |
| `scope_on_refresh` | No | Also send `scope`, with the same list as the sign-in request, when the gateway exchanges a refresh token. Default `false`: the refresh request omits `scope`. Most IdPs return an id_token on every refresh and don't need this. Set `true` when your IdP returns an id_token on refresh only if asked for `openid` again, which Okta documents for its refresh grant. Without an id_token, every refresh depends on the IdP's userinfo endpoint accepting the refreshed access token. If you gate sign-in or match policies on groups and your IdP's refresh-time id_token omits them, also set `userinfo_fallback: true` so the gateway fills them from the userinfo endpoint. An IdP that granted fewer scopes than requested can reject the refresh with `invalid_scope`, including for existing sessions if you add entries to `scopes` while this is on. Unset the key if refreshes start failing at `token_endpoint` after you set it. Requires Claude Code v2.1.260 or later on the gateway server. |
| `extra_auth_params` | No | Extra query parameters appended to the IdP authorization request, verbatim. This is the override mechanism for IdP-specific behavior, such as `access_type: offline` for Google refresh tokens, `domain_hint` for some Entra tenants, or `acr_values` for step-up flows. Cannot override the gateway-managed protocol params: `state`, `nonce`, `redirect_uri`, PKCE, `scope`, `response_type`, `response_mode`, and `client_id`. |
| `userinfo_fallback` | No | When the id_token omits email or groups, fetch them from `/userinfo`. Needed for Keycloak lightweight access tokens, the Okta org server, and ADFS minimal tokens. The id_token stays authoritative; userinfo only fills gaps. Default `false`. |
| `use_pkce` | No | Send a PKCE (S256) challenge on the authorization request. Default `true`. Set `false` only if your IdP rejects PKCE for this confidential client. |
| `clock_skew_seconds` | No | Tolerate clock drift when validating id_token time claims. Default `0`, which is strict. Raise if you see "token expired / not yet valid" errors right after sign-in due to host/IdP clock skew. |
| `token_endpoint_auth_method` | No | How the gateway authenticates to the IdP's token endpoint: `client_secret_basic`, `client_secret_post`, or `private_key_jwt` for [certificate client authentication](#certificate-client-authentication). By default the gateway picks one of the two `client_secret` methods from what the IdP advertises. |
| `client_assertion` | With `private_key_jwt` | A block with `private_key_pem` and `certificate_pem`: the private key and certificate for [certificate client authentication](#certificate-client-authentication). Requires v2.1.284 or later. |
| `id_token_signed_response_alg` | No | Expected id_token signing algorithm. Default `RS256`. Set for IdPs that sign with ES256, PS256, or EdDSA. |
| `additional_authorized_parties` | No | Extra `azp` values to accept beyond `client_id`, for Keycloak broker and token-exchange flows |
| `discovery_url` | No | Fetch the discovery document from this URL instead of deriving it from `issuer`, for IdPs behind a proxy that rewrites the issuer host. The path must contain `/.well-known/`. |
| `use_proxy` | No | Send the gateway's own IdP requests through the forward proxy in `HTTPS_PROXY` or `HTTP_PROXY`, honoring `NO_PROXY`. `false` keeps those requests direct. Requires v2.1.227 or later; see [IdP requests through a forward proxy](#idp-requests-through-a-forward-proxy) below. |
| `form_action_origins` | No | Additional origins for the `/device` page's `Content-Security-Policy: form-action` directive. The gateway already allows `'self'` and the discovered `authorization_endpoint` origin, but Chrome enforces `form-action` against the entire redirect chain. If your IdP redirects through a second host, such as Azure AD federated to ADFS, hub-spoke Okta, or a corporate SSO interceptor, list every origin the authorization request may redirect through. |
| `ca_cert_pem` | No | The PEM-encoded CA certificate itself, not a path to a file. For IdP requests only, this certificate replaces all other trusted CAs. To load a mounted file, write `${file:/etc/gateway/idp-ca.pem}`. Use for Keycloak or Dex behind corporate PKI. |

#### Read groups from a list of objects

If your IdP sends roles in a list of objects, such as one entry per application, read groups from it with `groups_jsonpath` in place of `groups_claim`.

This example reads the role names from the entry whose `resource_id` is `<id>`. Replace the field names and `<id>` with your IdP's:

```yaml theme={null}
oidc:
  groups_jsonpath: $.user_authorization[?@.resource_id=='<id>'].permissions[*].name
```

The `groups_jsonpath` field accepts these parts of RFC 9535 JSONPath:

* `.name` or `['name']`: a field
* `[*]`: each entry in a list
* `[?@.field=='value']`: the entries whose `field` is that string

To keep other applications' roles from counting as groups, filter on an ID that your IdP assigns rather than a display name.

#### Certificate client authentication

If your identity provider authenticates OAuth clients with a certificate instead of a client secret, as Microsoft Entra does with certificate credentials, set `token_endpoint_auth_method: private_key_jwt`. Requires Claude Code v2.1.284 or later on the gateway server.

With this configuration the gateway sends no secret. It authenticates to the IdP's token endpoint with a short-lived JWT signed with the certificate's private key when a developer signs in and each time the gateway refreshes their session. The JWT is signed with RS256 and identifies the certificate by `x5t` and `x5t#S256` thumbprint headers rather than a `kid`. Your IdP must be able to find the registered certificate by thumbprint.

**1. Create the key and certificate**

Create an unencrypted RSA private key of at least 2048 bits, in PKCS#8 or PKCS#1 PEM form, and a certificate for it. The gateway refuses to start with any key that doesn't meet these conditions. This `openssl` command creates such a key with a self-signed certificate that is valid for one year:

```bash theme={null}
openssl req -x509 -newkey rsa:2048 -nodes -keyout idp-client.key -out idp-client.crt -days 365 -subj "/CN=claude-gateway"
```

It writes `idp-client.key` and `idp-client.crt` to the current directory. Copy or mount both files where the gateway can read them. The example in step 3 uses `/etc/gateway/`.

**2. Upload the certificate to the IdP**

Upload the certificate, not the private key, to the gateway's app registration at the IdP.

**3. Add the key and certificate to gateway.yaml**

Give the gateway the private key and the certificate in a `client_assertion` block. Leave `client_secret` out, because the gateway refuses to start when one is set together with `private_key_jwt`. This `oidc` block authenticates the gateway to a Microsoft Entra tenant with a certificate:

```yaml theme={null}
oidc:
  issuer: https://login.microsoftonline.com/<tenant-id>/v2.0
  client_id: <application-id>
  token_endpoint_auth_method: private_key_jwt
  client_assertion:
    private_key_pem: ${file:/etc/gateway/idp-client.key}
    certificate_pem: ${file:/etc/gateway/idp-client.crt}
```

Both values are the PEM contents, not file paths, so load mounted files with `${file:/path}` as the example does. The gateway refuses to start unless `certificate_pem` is a single PEM certificate, without the rest of its chain, whose public key matches `private_key_pem`.

**4. Restart the gateway and check the boot log**

Restart the gateway and find this line in the boot log:

```text theme={null}
[gateway] 2026-10-01T23:07:40.512Z info oidc: client authentication private_key_jwt; certificate CN=claude-gateway, SHA-1 thumbprint DE92821854EE8BAA1D98C758FAA04AABE80B9F57, expires Oct  1 23:07:31 2027 GMT
```

Compare the SHA-1 thumbprint with the one the IdP shows for the certificate you uploaded. If the certificate has expired or isn't valid yet, the gateway still starts but logs a warning that sign-ins and refreshes will fail until you replace it. To confirm that the IdP accepts the certificate, have one developer sign in through the gateway.

#### Rotate the client certificate

The gateway reads the key and certificate once at boot, so a changed file takes effect only after a restart. Rotate in this order so that no token request presents a certificate the IdP doesn't have:

1. Upload the new certificate to the IdP alongside the old one.
2. Replace the key and certificate files that `gateway.yaml` loads, then restart the gateway. If you run several replicas, a [rolling restart](/docs/en/claude-apps-gateway-deploy#upgrades) works, because the IdP has both certificates until you remove the old one.
3. After every replica has restarted, remove the old certificate from the IdP.

#### IdP requests through a forward proxy

By default, the gateway's discovery, JWKS, token, and userinfo requests go direct to the IdP. To send them through your forward proxy on v2.1.227 or later, follow these steps:

1. Set `oidc.use_proxy: true` in `gateway.yaml`.
2. Set `HTTPS_PROXY` or `HTTP_PROXY` to an `http://` proxy URL in the gateway's environment.
3. In the proxy, allow `CONNECT` to the IP address of the issuer and of every host the discovery document names. The gateway resolves each hostname itself and asks the proxy for that address.
4. Allow the gateway's [other outbound requests](#proxy-only-egress) in the proxy too, such as upstreams, telemetry, and Google group lookups.

`ca_cert_pem` and the [SSRF guard](/docs/en/claude-apps-gateway-deploy#ssrf-guard) apply on the proxied path as well.

While [proxy-only egress](#proxy-only-egress) is active, IdP requests follow the proxy unless you set `use_proxy: false`, and the gateway sends the proxy each IdP hostname without resolving it first.

##### Connect to the IdP by hostname

If your proxy refuses `CONNECT` to IP addresses and you need `NO_PROXY` entries, which rule out [proxy-only egress](#proxy-only-egress), have the gateway hand the proxy your IdP's hostnames instead. Requires v2.1.331 or later.

1. Set `oidc.use_proxy: true` in `gateway.yaml`.
2. Set `CLAUDE_GATEWAY_IDP_CONNECT_BY_HOSTNAME=1` in the gateway's environment.
3. Keep the hosts in your IdP's discovery document out of `NO_PROXY` and `no_proxy`.
4. Use `https` for each IdP URL that goes through the proxy. An `http://` one fails with an `ECONNREFUSED_SSRF` error.

These setups need one more change:

* **Amazon Cognito as your IdP**: write AWS entries in `NO_PROXY` and `no_proxy` as full hostnames, because `.amazonaws.com` matches Cognito.
* **`provider: anthropic` upstreams, their Workload Identity Federation token exchange, or `telemetry.forward_to`**: allow `CONNECT` to those hosts' IP addresses in the proxy. The gateway still connects to them by IP address.

> [!WARNING]
>
> With `CLAUDE_GATEWAY_IDP_CONNECT_BY_HOSTNAME` set, the gateway no longer checks the address that a proxied IdP hostname resolves to. Allow the IdP's hosts in the proxy, and have it refuse a name that resolves to a loopback, unspecified (`0.0.0.0`), link-local, or cloud metadata address.

#### Proxy-only egress

With proxy-only egress, the gateway sends hostnames to your forward proxy without resolving them. Turn it on when the proxy refuses `CONNECT` to an IP address, or when the pod reaches other hosts only through the proxy and can't resolve public DNS names itself. Requires v2.1.277 or later.

> [!WARNING]
>
> Turn this on only when the proxy's allowlist is at least as strict as the gateway's own check. A proxy that connects anywhere it's asked removes the gateway's [SSRF guard](/docs/en/claude-apps-gateway-deploy#ssrf-guard) for the requests it carries.
>
> While proxy-only egress is active, the gateway doesn't check the address a proxied hostname resolves to. The proxy must refuse these destinations both by name and by resolved address:
>
> * Cloud metadata endpoints such as `169.254.169.254` and `metadata.google.internal`
> * Link-local addresses
> * The proxy host's own loopback and the unspecified address, `0.0.0.0`

Proxy-only egress stays off unless the gateway's environment meets all three of these conditions:

* `HTTPS_PROXY` or `HTTP_PROXY` is set.
* `NO_PROXY` and `no_proxy` are empty. If your platform injects either into pods, set both to an empty value on the gateway container.
* `CLAUDE_GATEWAY_ALLOW_LOOPBACK` isn't turned on. Give a collector or IdP on the pod's own loopback an address the proxy can reach, because the gateway refuses `localhost`-style names while proxy-only egress is active.

You turn it on with an environment variable, so that nothing in `gateway.yaml` can relax the gateway's address check.

Set `CLAUDE_GATEWAY_PROXY_IS_EGRESS_BOUNDARY=1` in the gateway's environment, next to the proxy variables:

```bash theme={null}
export HTTPS_PROXY=http://proxy.corp.example.com:3128
export NO_PROXY=
export no_proxy=
export CLAUDE_GATEWAY_PROXY_IS_EGRESS_BOUNDARY=1
```

In the proxy, allow every destination the gateway needs, including an internal collector and any host configured by IP address.

To confirm it's active, find the `network: proxy <host> is the egress boundary` line in the boot log at the default log level. If one of the three conditions isn't met, the log shows a warning naming the variable, and the gateway keeps the default behavior.

The following table shows how outbound requests leave a gateway that has `HTTPS_PROXY` set:

| Outbound request | Default | Proxy-only egress active |
| - | - | - |
| `provider: anthropic` upstreams, Workload Identity Federation token exchange, `telemetry.forward_to` exports | Resolved and checked locally, then `CONNECT` to the checked IP address through the proxy. A telemetry collector listed in `NO_PROXY` is reached directly instead | Hostname handed to the proxy |
| IdP discovery, JWKS, token, and userinfo | Direct unless [`oidc.use_proxy: true`](#idp-requests-through-a-forward-proxy), then `CONNECT` to the checked IP address, or to the hostname if you [connect by hostname](#connect-to-the-idp-by-hostname) | Hostname handed to the proxy, unless `oidc.use_proxy: false` keeps an internal IdP direct |
| Amazon Bedrock, Claude Platform on AWS, Claude Models on Google Cloud (Anthropic managed), Google Cloud's Agent Platform, and Microsoft Foundry upstreams; Google group lookups | Hostname handed to the proxy | Unchanged |

### `session`

The `session` block shapes the bearer tokens the gateway mints after sign-in: the secret that signs them and how long they live.

| Field | Required | Description |
| - | - | - |
| `jwt_secret` | Yes | At least 32 bytes of entropy, for example from `openssl rand -base64 32`. Signs the gateway's HS256 bearer tokens. Accepts a single string or an array for rotation: index 0 signs and all entries verify. To rotate the secret, see [JWT secret rotation](/docs/en/claude-apps-gateway-deploy#jwt-secret-rotation). |
| `ttl_hours` | No | Gateway bearer token lifetime. Default `1`. The CLI silently refreshes before expiry when the IdP issues refresh tokens. A shorter lifetime deprovisions faster; a longer one makes fewer IdP round-trips. If your IdP can't issue refresh tokens because `offline_access` is unavailable, there is no silent refresh, so raise this to `8` or `12` to avoid sending developers back to the browser login every hour. |

### `store`

The `store` block points the gateway at its PostgreSQL database, which holds device grants and rate-limit counters.

| Field | Required | Description |
| - | - | - |
| `postgres_url` | Yes | `postgres://` or `postgresql://` URL with one host, not a comma-separated list. The gateway runs its own schema migrations at boot and on upgrade, so the role needs rights to create and alter tables on the target schema. See [Upgrades](/docs/en/claude-apps-gateway-deploy#upgrades) and [Postgres](/docs/en/claude-apps-gateway-deploy#postgres). |
| `username` | No | Overrides the user in `postgres_url` |
| `password` | No | Database credential. Set it here rather than in `postgres_url` so the credential stays out of the URL. Accepts any characters and takes precedence over URL credentials. |
| `max_connections` | No | Postgres connection-pool size per replica. Default `5`. With [spend limits](#admin) enabled, the gateway makes a few database operations per inference request, so raise it for a dedicated database under load, within what [Size the connection pool](/docs/en/claude-apps-gateway-deploy#size-the-connection-pool) allows. |
| `connect_timeout_seconds` | No | Seconds the gateway waits when it opens a Postgres connection. A whole number from `1` to `60`, default `5`. Raise it if connection attempts time out when a new gateway instance starts. Requires Claude Code v2.1.274 or later on the gateway server. |
| `readiness_grace_seconds` | No | How many seconds `/readyz` keeps reporting ready after Postgres stops answering. A whole number from `0` to `3600`, default `0`. See [Outage behavior](/docs/en/claude-apps-gateway-deploy#outage-behavior) for how to pick a value. Requires Claude Code v2.1.282 or later on the gateway server. |

For local development, point `postgres_url` at a throwaway Postgres container, for example `docker run --rm -p 127.0.0.1:5432:5432 -e POSTGRES_HOST_AUTH_METHOD=trust postgres`.

### `upstreams`

`upstreams` is an ordered list. The gateway forwards inference to the first upstream that resolves the requested model, passing over any upstream whose [`groups` list](#send-each-team-to-its-own-upstream) excludes the developer.

On `5xx`, `429`, `401`, `403`, `404`, or timeout the gateway fails over to the next upstream; other `4xx` doesn't, because those errors are attributable to the request. Failover on `404` requires gateway v2.1.198 or later.

The gateway doesn't fail over on these `429` and `403` responses:

* **`429`**: an upstream with `forward_user_identity: true` returned it to a request that carried the developer's email. See [how a per-user limit denial reaches the developer](#per-user-identity-headers-for-a-proxy-you-run).
* **`403`**: Amazon Bedrock returned it to a request that carried a [user profile ID](https://platform.claude.com/docs/en/manage-claude/user-profiles/platforms#amazon-bedrock), for a reason other than the gateway's AWS credentials or Bedrock IAM permissions. Check whether Anthropic has [restricted or banned that user profile](https://platform.claude.com/docs/en/manage-claude/user-profiles/manage-profiles#check-whether-anthropic-has-restricted-or-banned-a-profile). This exception requires gateway v2.1.348 or later.

> [!NOTE]
>
> After you rotate a key, token, or key file that you gave an upstream in its `auth` block, [restart the gateway](/docs/en/claude-apps-gateway-deploy#upgrades), because it reads them at startup. A new token in [`identity_token_file`](#anthropic-api) takes effect without a restart.

#### Upstream error messages

When an upstream returns a status the gateway doesn't [fail over](#upstreams) on, the developer receives that upstream's response.

When every upstream the gateway tries fails in a way it fails over on, the developer receives the first of these responses that applies:

1. The last `429`
2. The last `401` or `403`
3. The last `404`
4. The last `501`
5. The gateway's own `502`, `all upstreams failed (N attempted)`. N counts your [`upstreams`](#upstreams) entries, including skipped ones, minus any whose [`groups`](#send-each-team-to-its-own-upstream) list excludes the developer.

When the gateway returns an upstream's response, it keeps the upstream's status code. An Anthropic API upstream's error body reaches the developer unchanged.

Upstreams other than `provider: anthropic` can name your account IDs, role ARNs, and project IDs in their error text. The gateway records that full text in the [operational log](/docs/en/claude-apps-gateway-deploy#logs). The developer sees messages such as these from those upstreams:

* `400` or `413` in Anthropic's standard error envelope: the upstream's own message, such as `prompt is too long`. Claude Platform on AWS, Agent Platform, and Microsoft Foundry return this envelope for model API rejections.
* `400` or `413` in the provider's own shape: a `capability_rejected:` token. When the gateway can't classify the rejection, `upstream rejected the request` on a `400` or `request too large for this upstream` on a `413`.
* Any other status: generic per-status copy, such as `upstream rate limit exceeded` on a `429`.

For example, the gateway replaces Amazon Bedrock's `Input is too long for requested model.` with `capability_rejected: prompt_too_long`. Claude Code [compacts automatically](/docs/en/errors#prompt-is-too-long) on that token, as it does on `prompt is too long`.

Keeping a cloud upstream's `400` or `413` message, or replacing it with a `capability_rejected:` token, requires gateway v2.1.233 or later.

#### Anthropic API

The minimal Anthropic upstream is an API key from the [Claude Console](https://platform.claude.com):

```yaml theme={null}
upstreams:
  - provider: anthropic
    auth:
      api_key: ${ANTHROPIC_API_KEY}
    # OR an OAuth bearer (e.g. a Workload-Identity-Federation-exchanged token):
    #   oauth_token: ${file:/var/run/secrets/anthropic-oauth-token}
    # base_url: https://api.anthropic.com   # default
```

The two credential forms differ in the header they send:

* **`api_key`**: sends `x-api-key`
* **`oauth_token`**: sends `Authorization: Bearer`. Use the bearer form when your org issues short-lived tokens instead of long-lived API keys. The bearer is read once at startup, so refresh by remounting the secret and restarting.

To use Workload Identity Federation instead of a static key or bearer, [create a federation rule](https://platform.claude.com/docs/en/manage-claude/workload-identity-federation). Then mount your workload's OIDC JWT as a file, such as a Kubernetes projected service-account token or a CI platform's id-token. The gateway exchanges the JWT for a short-lived bearer and refreshes it automatically.

```yaml theme={null}
upstreams:
  - provider: anthropic
    auth:
      federation_rule_id: ${ANTHROPIC_FEDERATION_RULE_ID}
      organization_id: ${ANTHROPIC_ORGANIZATION_ID}
      identity_token_file: /var/run/secrets/anthropic/id-token
      # workspace_id: wrkspc_...       # required if the rule covers >1 workspace
      # service_account_id: svac_...   # optional expected-target check
```

##### Per-user identity headers for a proxy you run

You can point a `provider: anthropic` upstream's `base_url` at a proxy you run instead of at the Anthropic API. To tell that proxy which developer sent each request, set `forward_user_identity: true` on that upstream. The proxy can then attribute spend per developer. Requires a gateway running Claude Code v2.1.233 or later.

For example, for a proxy at `upstream-gateway.internal.example.com`:

```yaml theme={null}
upstreams:
  - provider: anthropic
    base_url: https://upstream-gateway.internal.example.com
    auth:
      api_key: ${PROXY_KEY}
    forward_user_identity: true        # default false
```

The gateway adds these headers to every request it forwards to that upstream.

| Header | Value |
| - | - |
| `x-litellm-end-user-id` | The developer's email, when the IdP supplied one. |
| `x-claude-gateway-user-id` | The developer's IdP subject, from the token's `sub` claim. |
| `x-claude-gateway-user-email` | The developer's email, when the IdP supplied one. |

When the IdP token carries no email, the gateway sends only `x-claude-gateway-user-id` and omits the two email headers. If your IdP puts the email in a different claim, set [`oidc.email_claim`](#oidc) to that claim.

Your proxy doesn't receive the [`x-claude-code-*` headers](/docs/en/llm-gateway-protocol#request-headers) that Claude Code sends, such as `x-claude-code-session-id`. The gateway doesn't pass them to any upstream, so group requests by developer with the headers in the table above.

When your proxy answers `429` to a request that carried the developer's email, the gateway returns that response to the developer as-is instead of failing over to the next upstream, so your proxy's per-user budget or rate limit holds. The proxy's other responses follow the ordinary [failover rules](#upstreams). If a developer's IdP token carries no email, the gateway forwards their requests without the email headers, so a `429` to one of those requests counts as upstream capacity and fails over. Before v2.1.267 on the gateway server, every `429` failed over.

Set `forward_user_identity` only on an upstream whose `base_url` is a proxy you operate. The gateway sends developer emails to whatever server that `base_url` names. If the `base_url` is the Anthropic API, which is the default, the gateway refuses to start.

> [!NOTE]
>
> If you set `forward_user_identity` on an Amazon Bedrock upstream, the gateway exits at startup with `Unrecognized key(s) in object: 'forward_user_identity'`. If your proxy sits in front of Bedrock, list it as a `provider: anthropic` upstream instead. The gateway sends that upstream the Anthropic Messages format, so your proxy has to [translate requests for Bedrock](/docs/en/llm-gateway-protocol#format-mismatch-with-the-upstream). To name each developer to AWS instead, see [Per-developer AWS cost attribution](#per-developer-aws-cost-attribution).

#### Amazon Bedrock

To send inference through [Amazon Bedrock](/docs/en/amazon-bedrock), add a `bedrock` upstream with a region and AWS credentials:

```yaml theme={null}
upstreams:
  - provider: bedrock
    region: us-east-1
    auth: {}                           # preferred: AWS default credential chain
    # OR explicit credentials:
    # auth:
    #   aws_access_key_id: ${AWS_AKID}
    #   aws_secret_access_key: ${AWS_SK}
    #   aws_session_token: ${AWS_ST}
    # OR a Bedrock API bearer token:
    # auth:
    #   aws_bearer_token: ${AWS_BEARER_TOKEN}
    # Override the bedrock-runtime endpoint for FIPS or VPC-endpoint deployments:
    # base_url: https://bedrock-runtime-fips.us-east-1.amazonaws.com
```

An empty `auth` block uses the AWS SDK's default credential chain: env vars, `~/.aws/credentials`, ECS task role, EC2 instance metadata, or IRSA on EKS. In production, give the gateway pod an IAM role instead of embedding static keys in a container image.

The AWS setup for an Amazon Bedrock upstream covers permissions, model access, credentials, and regions:

| Setup | How |
| - | - |
| IAM permissions | Grant the gateway's principal `bedrock:InvokeModel` and `bedrock:InvokeModelWithResponseStream` on both the inference-profile ARNs and the underlying foundation-model ARNs. For the built-in catalog in US regions: `arn:aws:bedrock:<region>:<account>:inference-profile/us.anthropic.*` and `arn:aws:bedrock:*::foundation-model/anthropic.*`. Also grant `bedrock:CountTokens` on the foundation-model ARNs so the gateway can count input tokens. If you omit it, the gateway or Claude Code can send a billed model request to get a count. |
| Model access | Amazon Bedrock enables model access by default in commercial regions. The remaining account-level gate is Anthropic's one-time use case form: if no one in your AWS account has submitted it, open the Amazon Bedrock console, select an Anthropic model from the Model catalog, and complete the form. See [Submit use case details](/docs/en/amazon-bedrock#1-submit-use-case-details) for the AWS Organizations form and the permissions the submitter needs. |
| EKS (IRSA) | Create an IAM role with the policy above and a trust policy for your cluster's OIDC provider scoped to the gateway's service account. Annotate the service account with `eks.amazonaws.com/role-arn: arn:aws:iam::<acct>:role/claude-gateway`. `auth: {}` picks it up. |
| ECS / EC2 | Attach the IAM role to the task definition or instance profile. `auth: {}` picks it up. |
| Anywhere else | Pass credentials via the `AWS_ACCESS_KEY_ID`, `AWS_SECRET_ACCESS_KEY`, and `AWS_SESSION_TOKEN` env vars, or set them explicitly in `auth:` with `${VAR}` expansion |
| Region | `region:` is the API endpoint region. Cross-region inference profiles route across the geo (US, EU, APAC). For non-US or [AWS GovCloud (US)](#aws-govcloud-us) regions, or provisioned-throughput ARNs, add a [`models:`](#models) block with the right per-upstream IDs. |

##### Apply an Amazon Bedrock guardrail

To apply an Amazon Bedrock guardrail to every inference request the gateway sends through a Bedrock upstream, add a `guardrail` block to that upstream. Requires Claude Code v2.1.281 or later on the gateway server.

```yaml theme={null}
upstreams:
  - provider: bedrock
    region: us-east-1
    auth: {}
    guardrail:
      id: gr-abc123                    # guardrail ID or full ARN
      version: "1"                     # a published version number, or DRAFT
                                       # keep the quotes: a bare 1 fails at boot
```

Also grant `bedrock:ApplyGuardrail` on the guardrail to the principal that signs this upstream's requests: the gateway's AWS principal, or with [`assume_role`](#bedrock-in-another-aws-account) the role named in `role_arn`.

A guardrail affects other upstreams and requests in these ways:

* **Other `bedrock` upstreams**: set `guardrail` on every one or on none. The gateway refuses to start on a mix, because [failover](#multiple-upstreams) could otherwise send a request to a Bedrock upstream that has no guardrail.
* **Other providers**: the guardrail covers Bedrock upstreams only. The gateway sends requests to another provider in `upstreams` without the guardrail, or refuses to start if that provider is [`mantle`](#amazon-bedrock-mantle-endpoint).
* **Requests with an `amazon-bedrock-*` body field**: the gateway answers 400 when a `/v1/messages` request with a field such as `amazon-bedrock-guardrailConfig` reaches a Bedrock upstream that has `guardrail` set.

> [!WARNING]
>
> By default the gateway adds no input tags to prompts, so a guardrail filter that Amazon Bedrock applies only to tagged input doesn't run on traffic through the gateway. To add the tags, set [`input_tagging`](#add-guardrail-input-tags). For which filters depend on input tags, see [input tags](https://docs.aws.amazon.com/bedrock/latest/userguide/guardrails-tagging.html) in the Amazon Bedrock documentation.

##### Add guardrail input tags

To have the gateway add the input tags that an Amazon Bedrock guardrail's [prompt attacks filter](https://docs.aws.amazon.com/bedrock/latest/userguide/guardrails-prompt-attack.html) needs, set `input_tagging` in the `guardrail` block and restart the gateway. Set the same value on every `bedrock` upstream, or the gateway refuses to start. Requires Claude Code v2.1.316 or later on the gateway server. A gateway on a version that lacks the key exits at startup with `Unrecognized key(s) in object: 'input_tagging'`.

> [!WARNING]
>
> According to [Amazon Bedrock's documentation](https://docs.aws.amazon.com/bedrock/latest/userguide/guardrails-tagging.html), every filter in the guardrail stops evaluating untagged content once a request carries input tags. Try `input_tagging` on a test gateway before you set it on one that developers use.

`input_tagging` takes one of these values:

| `input_tagging` | Where the gateway tags text | After the guardrail blocks a prompt |
| :- | :- | :- |
| `last_message` | The `user` messages since Claude's last reply | In Claude Code, the next prompt can pass, and Claude then receives the blocked prompt as part of the conversation |
| `user_messages` | `user` messages | Later prompts in the session can be blocked as well, until the developer removes the blocked prompt |
| `all_messages` | `user` and `assistant` messages | Same as `user_messages` |
| `all_messages_and_system` | The system prompt and every message, including [mid-conversation system messages](/docs/en/llm-gateway-protocol#feature-pass-through) | Same as `user_messages` |

With `last_message`, if the `user` messages since Claude's last reply hold no text to tag, the gateway tags the mid-conversation system messages since that reply instead. A tool call counts as a reply.

Amazon Bedrock's guidance for the prompt attacks filter is to [tag user input so that the system prompt is excluded](https://docs.aws.amazon.com/bedrock/latest/userguide/guardrails-prompt-attack.html). If you set `all_messages_and_system`, a filter that flags Claude Code's own system prompt can block requests.

The example below tags text in every `user` message:

```yaml theme={null}
upstreams:
  - provider: bedrock
    region: us-east-1
    auth: {}
    guardrail:
      id: gr-abc123
      version: "1"
      input_tagging: user_messages
```

`user` messages can also hold text that Claude Code adds, such as [system reminders](/docs/en/glossary#system-reminder), so check on the test gateway that ordinary requests aren't blocked.

In Anthropic's testing, a tagged session kept its [prompt cache](/docs/en/prompt-caching) reads from one prompt to the next, and the tags added no input tokens.

##### What input tags don't cover

No `input_tagging` value stops a developer who deliberately puts text where no tag goes. Don't count on the guardrail to evaluate these parts of a request:

* **Content the gateway doesn't tag**: messages that your `input_tagging` value leaves out, tool definitions, tool call inputs, images, and PDFs, among others. Unless you set `all_messages_and_system`, the system prompt is untagged too.
* **Tool results**: these hold what Claude's tools return, such as file contents and web pages. In Anthropic's testing, a word filter didn't evaluate them, with or without tags.

If your AWS account or organization enforces a guardrail, see [Amazon Bedrock's documentation](https://docs.aws.amazon.com/bedrock/latest/userguide/guardrails-enforcements.html) for how that guardrail treats input tags.

##### Log which guardrail filter fired

To find out which Amazon Bedrock guardrail filter blocked a developer's request, set `guardrail_trace: true` on the Bedrock upstream, restart the gateway, and have the developer send the request again. Then find the request's `guardrail.trace` event in the [audit log](/docs/en/claude-apps-gateway-deploy#logs). Requires Claude Code v2.1.314 or later on the gateway server.

```yaml theme={null}
upstreams:
  - provider: bedrock
    region: us-east-1
    auth: {}
    guardrail:
      id: gr-abc123
      version: "1"
    guardrail_trace: true              # default false; beside guardrail, not inside it
```

The gateway writes a `guardrail.trace` event, without the matched text, when a filter fired or the guardrail's action is `INTERVENED`. Find the developer's events by `email` or `sub`. One streamed request can produce several events, and one of them can have an empty `filters` list, so read every event that has the same `request_id`.

A `guardrail.trace` event has these fields:

| Field | What it holds |
| - | - |
| `request_id` | The request's ID |
| `sub`, `email` | The developer's user ID and email |
| `upstream` | The upstream the reply came from |
| `action` | The guardrail's action, such as `INTERVENED` |
| `filters` | The filters that fired. The list is empty when AWS sends no filter detail |
| `filters[].side` | `input` or `output` |
| `filters[].guardrail` | The guardrail's ID |
| `filters[].policy` | The Bedrock policy and list, such as `contentPolicy.filters` or `sensitiveInformationPolicy.piiEntities` |
| Other `filters[]` fields | An entry can also carry fields such as `action`, `name`, `type`, `confidence`, `filterStrength`, `score`, and `threshold` |

The event leaves out the text a filter matched, including the `match` field of Bedrock's trace. Developers don't receive Bedrock's trace data, because the gateway removes it from each reply, streamed or not.

If a client sends an `amazon-bedrock-*` field in a `/v1/messages` request body, the gateway answers 400 on an upstream that sets `guardrail_trace`.

##### AWS GovCloud (US)

To use Amazon Bedrock in AWS GovCloud (US), change the upstream's region, your model IDs, and your IAM permissions. In GovCloud, use `us-gov.` inference profiles in place of the `us.` profiles in the gateway's built-in catalog.

1. Set the upstream's `region` field to `us-gov-west-1` or `us-gov-east-1`.
2. Run `aws bedrock list-inference-profiles --region <region>` to see the profiles your account has.
3. List each model you serve in the [`models`](#models) block with its `us-gov.` profile in the `upstream_model` field, keyed by the upstream's name, such as `bedrock: us-gov.anthropic.claude-sonnet-5` for an upstream with no `name` field.
4. Set `auto_include_builtin_models: false` to expose only the models you list.
5. In the [IAM permissions](#amazon-bedrock), write `arn:aws-us-gov:` for `arn:aws:` and `us-gov.anthropic.*` for `us.anthropic.*`.
6. Check that your `models` block includes Claude Code's default model and its [Haiku model for background tasks](/docs/en/llm-gateway-protocol#requests-and-defaults-by-connection-method). If it omits either one, add a policy as described after these steps.

Your first [policy](#managed) can [turn off settings from other managed sources](#precedence-with-other-managed-sources). To add the policy from step 6, follow these steps:

1. Set the policy's `availableModels` key to the `id` of each entry in your `models` block.
2. [Have sessions start on a model the policy allows](#start-sessions-on-a-model-the-policy-allows).

To use the FIPS endpoint, set the upstream's `base_url` field to `https://bedrock-runtime-fips.<region>.amazonaws.com`, because `AWS_USE_FIPS_ENDPOINT=true` doesn't move model requests.

> [!WARNING]
>
> If the gateway also has upstreams outside GovCloud, a developer's whole conversation can go to one of them without notice. To prevent that, give every upstream a [`groups` list](#send-each-team-to-its-own-upstream), and keep each developer's groups on upstreams that are all inside or all outside GovCloud. Requires v2.1.314 or later on the gateway server.

##### Bedrock in another AWS account

Set `assume_role` on a Bedrock upstream and the gateway uses its own AWS identity only to call `sts:AssumeRole` on a role you name, which can be in a different AWS account from the gateway. Every Bedrock request from that upstream is signed with the one-hour credentials STS returns, so no long-lived access key crosses accounts.

Requires a gateway running Claude Code v2.1.281 or later. An earlier gateway refuses to start when it finds the key.

```yaml theme={null}
upstreams:
  - name: bedrock-isolated
    provider: bedrock
    region: us-east-1
    auth: {}                           # the gateway's own role: it only calls STS
    assume_role:
      role_arn: arn:aws:iam::222222222222:role/claude-gateway-bedrock
      # external_id: ${BEDROCK_ROLE_EXTERNAL_ID}   # when the role's trust policy requires one
```

The `assume_role` block takes three keys:

| Key | Meaning |
| - | - |
| `role_arn` | The IAM role the gateway assumes, as an `arn:aws:iam::` or `arn:aws-us-gov:iam::` ARN. Give it the [Bedrock permissions](#amazon-bedrock) this upstream needs, `bedrock:CountTokens` included, plus `bedrock:ApplyGuardrail` when the upstream sets `guardrail`. |
| `external_id` | Optional. Sent as the external ID on every `sts:AssumeRole` call. Set it when the role's trust policy requires one, and quote it if it's all digits. |
| `session_name` | Optional. `email` or `sub` gives each developer their own session: see [Per-developer AWS cost attribution](#per-developer-aws-cost-attribution). Unset, every request uses one session named `claude-apps-gateway`. |

The role's trust policy names the gateway's own principal, such as its IRSA or ECS task role. That principal needs `sts:AssumeRole` on the role and no Bedrock permission of its own. Drop the `Condition` if you set no `external_id`.

```json theme={null}
{
  "Version": "2012-10-17",
  "Statement": [{
    "Effect": "Allow",
    "Principal": { "AWS": "arn:aws:iam::111111111111:role/claude-gateway" },
    "Action": "sts:AssumeRole",
    "Condition": { "StringEquals": { "sts:ExternalId": "your-external-id" } }
  }]
}
```

* If STS refuses or is unreachable, the gateway doesn't send the request with the upstream's own credentials. It logs the STS error with what to check, then tries the next upstream you listed. [Upstream error messages](#upstream-error-messages) covers what the client receives when no upstream succeeds. A later upstream without `assume_role` would serve the request with its own credentials, so list one only if that is what you want.
* The gateway calls the regional STS endpoint `sts.<region>.amazonaws.com`, which its network must reach. For the FIPS endpoint, set `AWS_USE_FIPS_ENDPOINT=true` in the gateway's environment rather than `use_fips_endpoint` in an AWS config file.
* `assume_role` needs SigV4 source credentials: the gateway refuses to start when it's set beside `aws_bearer_token`.
* Without a [`groups` list](#send-each-team-to-its-own-upstream), every developer the gateway admits can use this upstream. To limit which models a developer can use, set `availableModels` in a [`managed`](#managed) policy.
* To keep a model served through the role from also being served from another account, give it a custom id whose `upstream_model` map has only this upstream's name. For such an id the gateway skips every other upstream, so neither the request nor the token count for an aborted request can fail over to another account.
* A request for a built-in model name can still [reach this upstream](#multiple-upstreams), and the gateway signs it with the same role. List this upstream last unless its account should also serve those models.

This example gives one model a custom id that only the isolated upstream serves:

```yaml theme={null}
models:
  - id: restricted-claude-opus-4-8      # a custom id, not a built-in model name
    upstream_model:
      bedrock-isolated: us.anthropic.claude-opus-4-8   # the only upstream that serves it
```

##### Per-developer AWS cost attribution

By default the gateway signs Bedrock requests with one credential, so AWS sees all developers' requests under a single IAM principal. Add `session_name: email` to the [`assume_role`](#bedrock-in-another-aws-account) block and the gateway signs each developer's model requests with their own assumed-role session, named by their email. The role can be in the gateway's own account.

Requires a gateway running Claude Code v2.1.281 or later. [Cost attribution on AWS](/docs/en/claude-apps-gateway-on-aws#cost-attribution) covers the IAM role and where AWS billing shows the sessions.

> [!NOTE]
>
> For per-developer attribution, set `assume_role` with `session_name` on every `bedrock` and [`mantle`](#amazon-bedrock-mantle-endpoint) upstream except those that use `aws_bearer_token`. Those [can't take `assume_role`](#bedrock-in-another-aws-account), so their requests stay under one principal.

```yaml theme={null}
upstreams:
  - provider: bedrock
    region: us-east-1
    auth: {}                           # the gateway's own role: it only calls STS
    assume_role:
      role_arn: arn:aws:iam::123456789012:role/claude-gateway-bedrock-user
      session_name: email              # or sub
```

Token-counting calls, and the one-token request that the gateway sends when it can't count, appear in AWS under the session `claude-apps-gateway`. In session names, a character other than ASCII letters, digits, and `_+,.@-` appears as `=XX` hex per UTF-8 byte. A name longer than 64 characters becomes a prefix plus a hash.

To name sessions by user ID, set `session_name: sub`. If a developer's token lacks the claim that `session_name` names, their requests aren't sent through this upstream, and the operator log says to switch to `sub` or set [`oidc.email_claim`](#oidc).

#### Amazon Bedrock Mantle endpoint

The `mantle` provider sends inference to Amazon Bedrock's [Mantle endpoint](/docs/en/amazon-bedrock#use-the-mantle-endpoint). It requires Claude Code v2.1.283 or later on every gateway replica.

The example below puts Mantle first, with an Amazon Bedrock upstream behind it to serve every model the `models` field leaves out:

```yaml theme={null}
upstreams:
  - provider: mantle
    region: us-east-1
    models: [claude-opus-4-7, claude-haiku-4-5]   # required
    auth: {}                           # AWS default credential chain
  - provider: bedrock
    region: us-east-1
    auth: {}
```

The table below lists the fields specific to a `mantle` upstream.

| Field | Required | Description |
| - | - | - |
| `region` | Yes | AWS region. The gateway derives the endpoint from it as `https://bedrock-mantle.<region>.api.aws/anthropic`. |
| `models` | Yes | The models your AWS account has been granted on Mantle, named as clients send them, such as `claude-haiku-4-5`. Only these go to this upstream, and every other model skips to the next one. |
| `auth` | No | Takes the same keys as the [Amazon Bedrock](#amazon-bedrock) upstream's `auth` block. |
| `assume_role` | No | The role that this upstream's requests go through, with the same keys as [on a `bedrock` upstream](#bedrock-in-another-aws-account), including `session_name` for [per-developer attribution](#per-developer-aws-cost-attribution). Requires a gateway running Claude Code v2.1.318 or later. An earlier gateway exits at startup with `Unrecognized key(s) in object: 'assume_role'`. |
| `base_url` | No | Override the derived endpoint. Keep the `/anthropic` path at the end. |

Grant [Mantle's IAM actions](/docs/en/amazon-bedrock#use-the-mantle-endpoint) to this upstream's `assume_role` role if you set one, otherwise to the upstream's AWS identity.

For a Mantle model ID that the gateway doesn't know, add an entry to the top-level [`models:`](#models) block whose `upstream_model` maps this upstream's name to that ID. Then put that entry's `id` in this upstream's `models` field too.

> [!WARNING]
>
> The gateway doesn't apply a [Bedrock guardrail](#apply-an-amazon-bedrock-guardrail) to requests it sends to Mantle. It refuses to start if you list a `mantle` upstream while any `bedrock` upstream sets `guardrail`.

For what Mantle's own error responses mean, see [Mantle endpoint errors](/docs/en/amazon-bedrock#mantle-endpoint-errors).

#### Claude Platform on AWS

Claude Platform on AWS serves the first-party Anthropic API on AWS infrastructure at `aws-external-anthropic.<region>.api.aws`. It uses first-party model IDs, honors `anthropic-beta` headers as sent, and serves `count_tokens`, so none of the Bedrock-specific translation applies. The `anthropicAws` provider requires Claude Code v2.1.198 or later; earlier gateway releases reject it at boot.

For the client-side deployment of the same platform, see [Claude Code on Claude Platform on AWS](/docs/en/claude-platform-on-aws). The gateway-side upstream:

```yaml theme={null}
upstreams:
  - provider: anthropicAws
    region: us-east-1
    workspace_id: wrkspc_...
    auth:
      api_key: ${ANTHROPIC_AWS_API_KEY}   # sent as x-api-key
    # OR SigV4 via the AWS default credential chain:
    # auth: {}
    # OR explicit SigV4 credentials:
    # auth:
    #   aws_access_key_id: ${AWS_ACCESS_KEY_ID}
    #   aws_secret_access_key: ${AWS_SECRET_ACCESS_KEY}
    # Override the derived endpoint:
    # base_url: https://aws-external-anthropic.us-east-1.api.aws
```

The platform runs in a separate AWS account from Amazon Bedrock and signs SigV4 requests for its own service name, `aws-external-anthropic`, so a Bedrock-scoped IAM role doesn't authorize it. An API key in `auth.api_key` takes precedence when SigV4 credentials are also set. An empty `auth` block uses the AWS SDK's default credential chain, the same chain the [Amazon Bedrock](#amazon-bedrock) upstream uses.

| Field | Required | Description |
| - | - | - |
| `region` | Yes | AWS region, lowercase letters, digits, and hyphens. The gateway derives the endpoint from it as `https://aws-external-anthropic.<region>.api.aws`. |
| `workspace_id` | Yes | Sent as a header on every request; the platform requires it |
| `auth.api_key` | No | API key for the platform, sent as `x-api-key`. Not a bearer token: the two auth modes are an API key or SigV4. |
| `auth.aws_access_key_id` / `auth.aws_secret_access_key` | No | Explicit SigV4 credentials. Setting one without the other fails at boot. `auth.aws_session_token` is accepted alongside them. |
| `base_url` | No | Override the derived endpoint |

Because the platform resolves first-party model IDs, most built-in models route to it with no [`models:`](#models) block. To offer [Opus 5.6 or Sonnet 5.6](#offer-a-later-opus-or-sonnet), add the block. In each entry's `upstream_model` map, set the `anthropicAws` key to the first-party ID.

#### Claude Models on Google Cloud (Anthropic managed)

Claude Models on Google Cloud (Anthropic managed) is the Anthropic-operated Claude API, reached through your Google Cloud project. To send model requests to it, add an upstream with the `anthropicGoogleCloud` provider.

Before you add the upstream, upgrade your gateway replicas to Claude Code v2.1.307 or later and [set up the service in a Google Cloud project](https://platform.claude.com/docs/en/build-with-claude/claude-models-on-google-cloud/anthropic-managed#set-up-your-account). Grant `roles/claude.user` on that project to the identity that the gateway's Google credentials resolve to.

This example authenticates with Application Default Credentials:

```yaml theme={null}
upstreams:
  - provider: anthropicGoogleCloud
    project_id: example-prod
    workspace_id: wrkspc_01ABCDEFGHIJKLMN
    auth: {}                           # Google credentials, not an API key; {} uses Application Default Credentials
    # OR the path to a service account key file:
    # auth: { service_account_json: /secrets/sa.json }
```

Both `project_id` and `workspace_id` are required: `project_id` is the ID of the project where you set up the service, and you can [find the `wrkspc_` ID](https://platform.claude.com/docs/en/build-with-claude/claude-models-on-google-cloud/anthropic-managed#find-your-workspace-id) in the Claude Console.

#### Google Cloud Agent Platform

To send model requests to Google Cloud's Agent Platform, add an upstream with the `vertex` provider. For the client-side setup, see [Claude Code on Google Cloud](/docs/en/google-vertex-ai).

In this example, the empty `auth` block uses Application Default Credentials:

```yaml theme={null}
upstreams:
  - provider: vertex
    region: us-east5
    project_id: example-prod
    auth: {}                           # preferred: Application Default Credentials
    # OR a service account key file:
    # auth: { service_account_json: /secrets/sa.json }
    # Override the aiplatform endpoint for Private Service Connect:
    # base_url: https://us-east5-aiplatform-<endpoint-name>.p.googleapis.com/v1
```

Set `region: global` to use the [global endpoint for Google Cloud's Agent Platform](https://cloud.google.com/vertex-ai/generative-ai/docs/learn/locations) instead of a regional one. Google then routes each request to an available region, so you don't track per-region model availability. Setting a specific region pins every request to it.

In Google Cloud, set up permissions, model access, and credentials for an Agent Platform upstream:

| Setup | How |
| - | - |
| IAM permissions | Grant the gateway's service account `roles/aiplatform.user` on the project, or a custom role with `aiplatform.endpoints.predict`. Enable Google Cloud's Agent Platform API (`aiplatform.googleapis.com`). |
| Model access | In Model Garden, enable the Claude models for your project. They publish to specific regions; check the model card for supported regions. |
| GKE (Workload Identity) | Bind a GCP service account to the gateway's Kubernetes service account and annotate the KSA with `iam.gke.io/gcp-service-account: claude-gateway@<proj>.iam.gserviceaccount.com`. `auth: {}` picks it up. |
| Cloud Run / GCE | Set the service's service account to one with `roles/aiplatform.user`. `auth: {}` picks it up. |
| Anywhere else | `auth: { service_account_json: /secrets/sa.json }`, the path to a JSON key file mounted as a secret. The field takes a file path, not the key contents, so no `${file:…}` expansion is involved. |
| Anywhere else, with Workload Identity Federation | Set up [Workload Identity Federation](https://docs.cloud.google.com/iam/docs/workload-identity-federation), then create a credential configuration file with [`gcloud iam workload-identity-pools create-cred-config`](https://docs.cloud.google.com/sdk/gcloud/reference/iam/workload-identity-pools/create-cred-config). Put the file on the gateway, set `GOOGLE_APPLICATION_CREDENTIALS` to its path, and use `auth: {}`. If you chose a token file as the credential source, refresh that file before its token expires. |

#### Microsoft Foundry

For the client-side Microsoft Foundry deployment, see [Claude Code on Microsoft Foundry](/docs/en/microsoft-foundry). The gateway-side upstream:

```yaml theme={null}
upstreams:
  - provider: foundry
    resource: example-foundry              # https://example-foundry.services.ai.azure.com
    auth: { use_azure_ad: true }        # preferred: DefaultAzureCredential / Managed Identity
    # OR an API key:
    # auth:
    #   api_key: ${FOUNDRY_API_KEY}
```

`use_azure_ad: true` resolves through `DefaultAzureCredential`: Managed Identity on AKS, ACI, or App Service; the Azure CLI; or environment credentials. API keys work but are project-wide and don't rotate automatically. Microsoft Foundry's endpoint is derived from `resource:`; set the optional `base_url` to override it for sovereign clouds such as Azure Government.

| Setup | How |
| - | - |
| RBAC | Grant the gateway's identity the `Foundry User` or `Cognitive Services User` role on the Microsoft Foundry resource |
| Deployments | Microsoft Foundry uses admin-chosen deployment names, not canonical model IDs. Add a [`models:`](#models) block mapping each canonical ID to your deployment name. |
| AKS (workload identity) | Federate a User-Assigned Managed Identity with the cluster's OIDC issuer and bind it to the gateway's service account. `use_azure_ad: true` picks it up via `WorkloadIdentityCredential`. |
| ACI / App Service | Enable system-assigned or user-assigned managed identity on the resource. `use_azure_ad: true` picks it up. |
| Anywhere else | `auth: { api_key: "${FOUNDRY_API_KEY}" }`. Quote `${…}` inside `{ }`. |

#### Static headers on upstream requests

To add fixed headers to the requests the gateway sends to one upstream, set `headers:` on that upstream. Use it when a proxy you run in front of the provider routes or attributes traffic by a header. The provider receives the headers too unless your proxy removes them.

`headers:` requires Claude Code v2.1.277 or later on every gateway replica.

This example reaches a `provider: vertex` upstream through a proxy at `upstream-proxy.internal.example.com`. It sets the `x-source` header the proxy reads, and sends a token from the `PROXY_TOKEN` environment variable as `x-proxy-token`:

```yaml theme={null}
upstreams:
  - provider: vertex
    region: us-east5
    project_id: example-prod
    base_url: https://upstream-proxy.internal.example.com/v1
    auth: {}
    headers:
      x-source: claude-apps-gateway
      x-proxy-token: ${PROXY_TOKEN}
```

Values are printable ASCII text with no space at either end. Quote a number, `true`, or `false` so YAML reads it as text.

To keep a secret out of the config file, use [secret expansion](#secret-expansion) to load the value from an environment variable with `${VAR}` or from a file with `${file:/path}`. A `${VAR}` that resolves to an empty value stops the gateway from starting.

This table shows which requests to an upstream carry its headers:

| Request the gateway sends to this upstream | Carries `headers:` |
| - | - |
| `/v1/messages`, streaming or not, on any provider, and `/v1/messages/count_tokens` on a provider other than `bedrock` | Yes |
| A request that failed over from another upstream | Yes, this upstream's `headers:` only |
| Amazon Bedrock's `CountTokens` call, for `/v1/messages/count_tokens` and for a request the client abandoned | No. Have your proxy pass `/model/{id}/count-tokens` without these headers |
| The Workload Identity Federation token exchange | No |

On an Amazon Bedrock or Claude Platform on AWS upstream that signs requests with AWS SigV4, these headers are part of the signature, so your proxy must pass them through unchanged.

If you use a name the gateway reserves, it refuses to start, and the startup error names the header. Reserved names include:

* `authorization` and `x-api-key`
* `host`, `content-type`, and `user-agent`
* Any name starting with `anthropic-`, `x-goog-`, `x-amz-`, or `x-amzn-`

#### Multiple upstreams

To fail over across regions, accounts, or providers, list more than one upstream. The gateway tries them in order and moves to the next one on [a response that fails over](#upstreams). Multiple upstreams of the same provider must set a distinct `name:`.

While an upstream is down, every request that reaches it still tries it and waits for it to fail before moving on.

The gateway waits this long for a response to start:

* **`provider: anthropic` upstreams**: [`timeouts.upstream_ttfb_ms`](#http-tuning), 120 seconds by default
* **Other providers**: up to one hour. To shorten that wait for streaming requests, set `timeouts.upstream_ttfb_ms` on gateway v2.1.295 or later. Non-streaming model requests wait up to one hour either way

This example routes a provisioned-throughput Amazon Bedrock allotment first, overflows to on-demand and a second account, and falls back to the Anthropic API last:

```yaml theme={null}
upstreams:
  # Primary: provisioned throughput in your home region.
  - name: bedrock-pt
    provider: bedrock
    region: us-east-1
    auth: {}
  # Overflow: on-demand cross-region.
  - name: bedrock-od
    provider: bedrock
    region: us-west-2
    auth: {}
  # Different account: a separate Bedrock allotment via static keys.
  - name: bedrock-acct2
    provider: bedrock
    region: us-east-1
    auth:
      aws_access_key_id: ${ACCT2_AKID}
      aws_secret_access_key: ${ACCT2_SK}
  # Last resort: direct Anthropic API.
  - name: anthropic-fallback
    provider: anthropic
    auth:
      api_key: ${ANTHROPIC_API_KEY}

# Per-upstream model IDs are keyed on the upstream's `name:`.
models:
  - id: claude-opus-4-8
    label: Claude Opus 4.8
    upstream_model:
      bedrock-pt: arn:aws:bedrock:us-east-1:111111111111:provisioned-model/abcdef
      bedrock-od: us.anthropic.claude-opus-4-8
      bedrock-acct2: us.anthropic.claude-opus-4-8
      anthropic-fallback: claude-opus-4-8
```

Common routing choices map to these settings:

| Lever | How |
| - | - |
| Different regions | One Amazon Bedrock upstream per region, each with its own `region:`. For non-US or [AWS GovCloud (US)](#aws-govcloud-us) regions, use a [`models:`](#models) block. |
| Different accounts | One Amazon Bedrock upstream per account. The default chain (`auth: {}`) uses the pod's identity; for a second account, add [`assume_role`](#bedrock-in-another-aws-account) to reach it with short-lived credentials, or set explicit credentials or a bearer token in `auth:`. |
| Different teams | Give each team's upstream a `groups` list, so that only developers in those IdP groups reach it. See [Send each team to its own upstream](#send-each-team-to-its-own-upstream). |
| Provisioned throughput | Map the model to the provisioned-throughput ARN in `models:` for that upstream's name. Other upstreams keep the on-demand ID, so provisioned capacity is exhausted before failing over. |
| VPC / FIPS endpoints | Set `base_url:` on the upstream to your VPC endpoint or FIPS endpoint URL |
| Model-scoped routing | A custom model `id`, one that isn't a built-in Claude model, skips the upstreams absent from its `upstream_model:` map. An upstream with a `models` list, which a [`mantle` upstream](#amazon-bedrock-mantle-endpoint) must have, is tried only for those models. |
| Built-in model routing | On an upstream with no `models` or `groups` list, the gateway tries built-in models in order and uses the provider's default ID where the `upstream_model:` map has no entry. For a built-in model the provider has a default ID for, the map changes which ID an upstream receives rather than whether it is tried. |

Failing over between cloud providers, or to the direct Anthropic API, changes which agreement, geography, and other terms govern the request.

#### Send each team to its own upstream

To send each team's requests to its own AWS account or Google Cloud project, list one upstream per team and give each one a `groups` list. Only developers in a listed IdP group reach that upstream, on the first try and on [failover](#multiple-upstreams). Every provider takes `groups`. Requires Claude Code v2.1.314 or later on every gateway replica.

This example gives the `payments-eng` and `search-eng` groups an AWS account each, and adds an upstream with no `groups` list that every developer can use:

```yaml theme={null}
upstreams:
  - name: bedrock-payments
    provider: bedrock
    region: us-east-1
    auth: {}
    assume_role:
      role_arn: arn:aws:iam::111111111111:role/claude-gateway-bedrock
    groups: [payments-eng]
  - name: bedrock-search
    provider: bedrock
    region: us-east-1
    auth: {}
    assume_role:
      role_arn: arn:aws:iam::222222222222:role/claude-gateway-bedrock
    groups: [search-eng]
  - name: bedrock-shared               # no groups: open to everyone, so listed last
    provider: bedrock
    region: us-east-1
    auth: {}
```

With the example config, each developer's requests start at the first upstream in their row and move to the next on failover:

| Developer's groups | Upstreams, in order |
| - | - |
| `payments-eng` | `bedrock-payments`, then `bedrock-shared` |
| `search-eng` | `bedrock-search`, then `bedrock-shared` |
| `payments-eng` and `search-eng` | `bedrock-payments`, then `bedrock-search`, then `bedrock-shared` |
| Neither | `bedrock-shared` |

When a team's upstream denies the requested model with a `403` that [fails over](#upstreams), the gateway tries the next upstream in that team's row that serves the model.

To keep the team on one upstream, give every upstream a `groups` list, and make sure no other upstream lists a group the team's developers are in. That team then has no failover, and requests from developers in no listed group [fail with a `400`](#what-happens-when-a-developer-is-in-no-listed-group).

To get each developer to the upstream you intend, write entries that match exactly and put open upstreams last:

* **Entries**: write each group exactly as your IdP sends it in the [groups claim](#oidc), which [`match.groups`](#managed) also reads. The gateway doesn't check entries against your IdP, so a misspelled group loads without a warning.
* **Order**: put an upstream that has no `groups` list last. It serves everyone, so listed earlier it takes a team's requests ahead of that team's own upstream.

To offer a model that only one team's upstream has, list it in [`models`](#models) under a custom ID that maps to that upstream alone. If the gateway also offers its built-in ID, other developers can [start on it by default](#which-opus-and-sonnet-versions-developers-get), and their requests can fail.

> [!WARNING]
>
> Before you roll back to a gateway earlier than v2.1.314, remove each upstream that has a `groups` list and every `upstream_model` key or pricing override that names it. Keep at least one upstream. With only the `groups` key gone, that upstream is open to every developer. A key or override that still names a removed upstream stops the gateway from starting, with `references unknown upstream`.

##### What happens when a developer is in no listed group

If every upstream has a `groups` list, a developer in none of those groups sees this error, and the gateway contacts no provider:

```text theme={null}
API Error: 400 you aren't in a group that can use this gateway. Ask your administrator to add you to one
```

Add the developer to a listed group in your IdP, or add an upstream with no `groups` list.

The gateway reads a developer's groups again at each token refresh. If your IdP omits groups from a refresh, the developer then has none, and the session ends if you set [`oidc.allowed_groups`](#oidc). Otherwise, their requests move to an upstream with no `groups` list, or fail with that error when every upstream has one.

If your IdP's userinfo endpoint returns the groups claim and `oidc.google_groups` isn't set, set [`oidc.userinfo_fallback`](#oidc) to `true` to fill in the groups from there.

## Optional sections

A `gateway.yaml` file can also include these sections.

### `login_notice`

To show developers a notice when they sign in, set the top-level `login_notice` key to the notice text, up to 500 characters. This example says who the gateway is for and where to ask for access:

```yaml theme={null}
login_notice: This gateway is for Example Corp staff. For access questions, email it-help@example.com.
```

Developers see the text under `Notice from <gateway hostname>` on the gateway's verification page in the browser and on the interactive sign-in screen in the terminal. The notice appears before sign-in, so anyone who can reach the gateway can read it.

Requires Claude Code v2.1.319 or later on every gateway replica, and also on the developer's machine for the terminal screen.

### `admin`

Optional. Enables `/v1/organizations/spend_limits`, which mirrors Anthropic's public Admin API, and per-developer spend enforcement on `/v1/messages`. See [Spend limits](/docs/en/claude-apps-gateway-spend-limits) for how caps are set and enforced; this section covers the `gateway.yaml` keys that turn the feature on and tune it.

```yaml theme={null}
admin:
  # Named static API keys for the admin endpoints, sent as x-api-key.
  # The id appears in the audit log as admin-key:<id> so each key is
  # attributable. Array for rotation: add the new key, roll clients,
  # remove the old.
  write_keys:
    - { id: terraform, key: "${GATEWAY_ADMIN_WRITE_KEY_TF}" }
    - { id: ci,        key: "${GATEWAY_ADMIN_WRITE_KEY_CI}" }
  read_keys:
    - { id: reporting, key: "${GATEWAY_ADMIN_READ_KEY}" }
  # IdP groups granted full admin via the normal gateway JWT (no API key).
  admin_groups: [platform-finops]
  blocked_message: request an increase at https://go.example.com/claude-limits
  # Try eng-platform's pooled budget first, then eng-all's, then any other group's.
  pooled_conflict_rule: priority_list
  pooled_priority_order: [eng-platform, eng-all]
```

The `admin` block takes these fields:

| Field | Required | Description |
| - | - | - |
| `write_keys` | No | Array of `{id, key}`. An `x-api-key` matching one of these can list, set, and delete spend limits. Key values must be at least 32 characters; `id`s must be unique across `read_keys` and `write_keys`. |
| `read_keys` | No | Array of `{id, key}`. Read-only: every `GET` endpoint, including listing caps, fetching one by ID, and reading [`/effective`](/docs/en/claude-apps-gateway-spend-limits#%2Feffective) and [`/audit`](/docs/en/claude-apps-gateway-spend-limits#%2Faudit). |
| `admin_groups` | No | IdP group names. A gateway JWT whose `groups` claim includes one of these has full admin access, read and write, and audits as `oidc:<sub>`. Use this for human admins; use API keys for machines. An empty entry in this list stops the gateway at boot. See [Matcher values that stop the gateway at boot](#matcher-values-that-stop-the-gateway-at-boot). |
| `blocked_message` | No | Appended verbatim to the `429 billing_error` a blocked developer sees. Write the whole instruction, such as a URL or a Slack channel. When unset, the gateway sends only the default message. See [How enforcement works](/docs/en/claude-apps-gateway-spend-limits#how-enforcement-works). |
| `audit_retention_days` | No | Default `365`. Older `admin_audit` rows are swept. |
| `spend_retention_months` | No | Default `13`. `spend` counter rows older than this are swept. The default keeps a full year plus the current partial month for year-over-year reporting. |
| `identity_retention_days` | No | Default `90`. Last-seen TTL for `principal_emails` rows, which hold each developer's email, display name, and groups (PII). Deliberately shorter than spend retention so a deprovisioned identity ages out while its spend counters remain. |
| `group_limit_mode` | No | `min` (default) or `max`. When a developer is in several groups with caps, `min` enforces the most restrictive and `max` the least. Used by both enforcement and `/effective`. |
| `pooled_conflict_rule` | No | `default_order` (default) or `priority_list`. The order the gateway tries a developer's pooled budgets in. See [Pooled budget order](#pooled-budget-order). Requires v2.1.319 or later. |
| `pooled_priority_order` | With `priority_list` | Up to 50 group names, each listed once and spelled as your IdP sends it. The groups whose pooled budgets the gateway tries first. See [Pooled budget order](#pooled-budget-order). Requires v2.1.319 or later. |
| `billing_group_tag` | No | A short label, such as `team`. Turns on [logging spend by group](/docs/en/claude-apps-gateway-spend-limits#log-spend-by-group). Requires v2.1.327 or later. |

#### Pooled budget order

A pooled budget is one monthly limit that a whole group spends against. To set one, add `pooled_budget` to the [request that sets the group's monthly cap](/docs/en/claude-apps-gateway-spend-limits#set-a-cap), as in `"pooled_budget": {"amount": "500000"}` for \$5,000. The request also takes the group's `scope`, `"period": "monthly"`, and `amount`, which stays each member's own cap.

For a developer in several such groups, each request counts against the first budget whose spend is below its limit, and is refused when every budget is used up. `pooled_conflict_rule` sets the order the gateway tries the budgets in:

* **`default_order`**: the largest limit first, and equal limits in ascending group-name order
* **`priority_list`**: the budgets of the groups in `pooled_priority_order`, in list order, then the other groups' budgets by group name

If you list groups without `pooled_conflict_rule: priority_list`, the gateway ignores the list and logs a warning at boot.

### `enforcement`

The `enforcement` block controls how spend-limit checks behave when the store is unavailable.

| Field | Required | Description |
| - | - | - |
| `fail_closed_on_error` | No | Default `false`. Spend enforcement fails open on a Postgres outage, so inference stays up. Set `true` to fail closed: over-cap developers are blocked, but so is everyone else if the store is unreachable. Setting `true` requires an [`admin:`](#admin) block. |

### `pricing`

The `pricing` block tells the spend meter what to charge instead of USD list price, so caps and [`/effective`](/docs/en/claude-apps-gateway-spend-limits#%2Feffective) reflect your contracted rates. Amounts stay in USD and remain an estimate.

The block has two prerequisites:

* Claude Code v2.1.227 or later on the gateway server. Earlier versions reject the unknown key at boot.
* An [`admin:`](#admin) block or, in v2.1.268 or later, a [`managed:`](#managed) block with at least one policy.

This example sets Sonnet 4.6 rates for the `bedrock-eu` upstream, then meters every amount at 85%:

```yaml theme={null}
pricing:
  multiplier: 0.85
  overrides:
    - upstream: bedrock-eu
      model: claude-sonnet-4-6
      input: 3.30
      output: 16.50
      cache_read: 0.33
      cache_write: 4.125
```

The block takes two fields:

| Field | Required | Description |
| - | - | - |
| `multiplier` | No | Default `1`. The meter multiplies every metered amount by this, whether list-priced or overridden, so `0.85` bills 85% of the price. Must be greater than 0 and at most 10, and a value above 1 is a [markup](#mark-prices-up). |
| `overrides` | No | Rows of `{upstream, model, input, output, cache_read, cache_write_5m, cache_write_1h}` in USD per million tokens. Each rate must be greater than 0 and at most 10000. |

Each `overrides` row needs all five rates, except that the legacy `cache_write` fills in whichever cache write rate isn't set. Before v2.1.334, use `cache_write` in place of the two cache write keys.

To set Haiku 5.5's [long-prompt rates](/docs/en/claude-apps-gateway-spend-limits#long-prompt-rates), add a `long_prompt` block to its row, containing `above_prompt_tokens: 100000`, `input`, `output`, `cache_read`, `cache_write_5m`, and `cache_write_1h`. Requires v2.1.334 or later.

#### How the meter matches an override row

An override row replaces list price for one model on one upstream. Set the `upstream` field to an [`upstreams[].name`](#upstreams) value. For per-region rates, give each region its own named upstream and one row per upstream.

In the `model` field, write one of these:

* **A built-in ID**, such as `claude-sonnet-4-6`: covers every dated form, regional Amazon Bedrock form, or Google Cloud's Agent Platform form the meter prices as that model
* **Any other string**, such as an alias or an inference-profile ARN: matches the ID the client sent or the string sent upstream, case-insensitively

Two rows for one upstream that name the same model fail boot. That includes two spellings of one built-in model, such as `claude-sonnet-4-6` and `us.anthropic.claude-sonnet-4-6`.

When several rows match a request, the meter picks the most specific one, in this order:

1. The row whose `model` is the exact string sent upstream
2. The row matching the exact ID the client sent
3. The row naming the built-in model

A row's rates also replace the higher [fast mode](/docs/en/fast-mode#understand-the-cost-tradeoff) rate, so fast and standard requests meter at the same rates. Web-search requests stay at the \$0.01 list price, times the multiplier.

#### Mark prices up

To meter more than the provider charges, for example at an internal chargeback rate, set `multiplier` above 1, up to 10. Requires Claude Code v2.1.271 or later on every gateway replica.

This example meters every request at 120% of the price:

```yaml theme={null}
pricing:
  multiplier: 1.2
```

With an [`admin:`](#admin) block, the markup also applies to spend limits. The meter counts 120% of the price, so developers reach their caps sooner.

If the gateway also [sends the rates to signed-in clients](#send-the-rates-to-signed-in-clients), developers need Claude Code v2.1.271 or later to see the markup.

#### Send the rates to signed-in clients

With v2.1.268 or later on the gateway server, the gateway also puts the rates from `pricing` into the [`managed`](#managed) policies it serves, as the [`modelPricing`](/docs/en/settings-reference#modelpricing) managed setting.

Developers matched by a policy then see the `pricing` rates in `/usage`, the status line, and OpenTelemetry. A developer who matches no policy receives no managed settings, so their figures stay at list price. Clients apply the setting in Claude Code v2.1.242 or later.

* What the gateway adds: unless a policy's `cli` block already sets `modelPricing`, the gateway adds the `multiplier` and, for every model ID a client can request, the override row of the first upstream that serves that ID. A rate that only a failover upstream charges stays on the gateway.
* Upstreams with a [`groups` list](#send-each-team-to-its-own-upstream): when one is the first upstream that serves a model ID, the gateway adds no row for that ID. Developers then see Claude Code's own rate for that ID, which is the model's standard rate when Claude Code recognizes the ID, times the `multiplier`.
* Opt one policy out: set `modelPricing` to `{}` in that policy's `cli` block, and its developers stay at list price.
* Keep a policy's own rates: a policy whose `cli` block sets `modelPricing` with its own `multiplier` or `overrides` keeps that `modelPricing` whole, and the gateway adds no rates of its own to it.

### `models`

The `models` block is an optional admin-curated model list, served at `/v1/models` and used to translate model IDs per upstream. It is required for non-US and [AWS GovCloud (US)](#aws-govcloud-us) Amazon Bedrock regions, Amazon Bedrock provisioned-throughput ARNs, and Microsoft Foundry deployment names.

This example maps one model to its ID on three upstreams:

```yaml theme={null}
auto_include_builtin_models: true   # false: expose only the list below
models:
  - id: claude-opus-4-8
    label: Claude Opus 4.8
    # description: optional text shown in clients that surface it
    upstream_model:
      anthropic: claude-opus-4-8
      bedrock: us.anthropic.claude-opus-4-8   # or an inference-profile ARN
      foundry: your-opus-deployment-name
```

Each key under `upstream_model` must match the `name` of a configured upstream, which defaults to the provider name. A key that matches no upstream fails boot, so omit the lines for providers you don't use.

To let developers use the `fable` alias with `auto_include_builtin_models: false`, add a `claude-fable-5` entry to the model list. That's the ID that the [alias](/docs/en/model-config#fable-alias-resolution) resolves to for developers signed in to the gateway. If the list has no Fable 5 entry, their messages fail with an error that starts with `API Error: 400 model claude-fable-5 is not in the operator's model allowlist`.

#### Offer Opus 5.6 or Sonnet 5.6

To offer Opus 5.6 or Sonnet 5.6, follow these steps, even when the `auto_include_builtin_models` setting is on:

1. Run Claude Code v2.1.354 or later on the gateway server.
2. List the model in the `models` block by its built-in ID, before any older Opus or Sonnet entries.
3. If an [upstream's own list](#multiple-upstreams) or a [policy's](#managed) `availableModels` list excludes the model, add the model to that list.

This `gateway.yaml` example lists Opus 5.6 before an older Opus and maps both to their Amazon Bedrock IDs:

```yaml theme={null}
models:
  - id: claude-opus-5-6
    upstream_model:
      bedrock: us.anthropic.claude-opus-5-6
  - id: claude-opus-4-8
    upstream_model:
      bedrock: us.anthropic.claude-opus-4-8
```

Until you list the model, requests for it fail with a 400 error that says the model `is not in the operator's model allowlist`.

#### Default models for gateway sessions

Developers who sign in to the gateway through `/login` start on Opus, as they do on [Claude Enterprise](/docs/en/model-config#default-model-setting) plans. From Claude Code v2.1.352, the default is the newest Opus that the gateway offers, and the `sonnet` alias uses the newest Sonnet. Before v2.1.352, developers start on Opus 4.7.

Before developers update Claude Code, check that your policies and provider account allow the newest Opus and Sonnet that the gateway offers, or [pin other versions](#pin-opus-and-sonnet-versions-for-gateway-sessions). Otherwise, requests can fail.

The models that your gateway offers can change the default:

* **You list an Opus in the `models` block**: developers get the newest one that you list by its built-in ID, from Opus 4.7 on. List newer versions first, or Claude Code can skip them. The same rules apply to Sonnet, from Sonnet 4.6 on.
* **You list no Opus**: with the [`auto_include_builtin_models`](#models) setting on, developers can move to newer versions as you upgrade the gateway. To offer Opus 5.6 or Sonnet 5.6, [list the model](#offer-a-later-opus-or-sonnet).
* **The gateway offers no Opus**: developers start on Sonnet.

A [default model](/docs/en/model-config#setting-your-model), a [policy](#start-sessions-on-a-model-the-policy-allows), or an upstream's [`models` list](#multiple-upstreams) can also change which model developers get.

#### Pin Opus and Sonnet versions for gateway sessions

To keep developers on specific Opus and Sonnet versions, or to use custom IDs, set `ANTHROPIC_DEFAULT_OPUS_MODEL` and `ANTHROPIC_DEFAULT_SONNET_MODEL` in their [managed settings](/docs/en/managed-settings).

This example keeps developers on Opus 4.7 and Sonnet 4.6:

```json theme={null}
{
  "env": {
    "ANTHROPIC_DEFAULT_OPUS_MODEL": "claude-opus-4-7",
    "ANTHROPIC_DEFAULT_SONNET_MODEL": "claude-sonnet-4-6"
  }
}
```

### `managed`

The `managed` block defines role-based access policies keyed on IdP groups or email domain. Policies are evaluated in order; by default the first match is selected, then merged onto the `match: {}` catch-all base. A user who matches two role policies gets only the first, so the second policy's deny rules don't apply unless you [apply every matching policy](#apply-every-matching-policy).

This example limits contractors to one model and denies them `WebFetch` and `WebSearch`:

```yaml theme={null}
managed:
  policies:
    # Specific groups first.
    - match: { groups: [eng-contractors] }
      cli:
        availableModels: [claude-sonnet-4-6]
        permissions: { deny: ["WebFetch", "WebSearch"] }
    # Default catch-all last: matches everyone who authenticated.
    - match: {}
      cli:
        availableModels: [claude-opus-4-8, claude-sonnet-4-6, claude-haiku-4-5]
        # Make the Default option in /model resolve inside each policy's
        # list. The eng-contractors policy inherits enforceAvailableModels.
        enforceAvailableModels: true
```

A `match: {}` catch-all, conventionally listed last, is treated as a base layer. Every other policy inherits any key it doesn't set from the catch-all, so per-role entries only need to list what differs from the org default. The merge rules depend on the key type:

* **Allow-lists**: `availableModels` and `permissions.allow`. A specific policy's list fully replaces the base's.
* **Deny-lists and hook arrays**: these take the union of base and policy:
  * `permissions.deny` and `permissions.ask`
  * `disabledMcpjsonServers` and `deniedMcpServers`
  * `blockedMarketplaces` and `deniedModels`
  * The `hooks` event-type arrays
* **Record-typed keys**: `env`, `modelOverrides`, and `skillOverrides`. These shallow-merge, so a per-role `env` block overrides keys it sets and inherits the rest from the base.
* **`sandbox`**: when you set a `sandbox` block in a policy other than `match: {}`, copy the rest of the catch-all's `sandbox` block into it, because yours replaces the catch-all's.

`availableModels` is also enforced server-side at `/v1/messages`, so a denied model returns `400` regardless of what the client sends. An empty list denies every model. The check also covers the model a session starts on before the developer picks one, so [start sessions on a model the policy allows](#start-sessions-on-a-model-the-policy-allows).

A request with a malformed `model` value fails at the gateway with a `400` and one of these messages:

* **`model is required`**: the value is missing or empty. Requires gateway v2.1.228 or later.
* **`model must be a string`**: the value isn't a string. Requires gateway v2.1.221 or later.

This table shows which users each form of the `match` block selects:

| Matcher | Behavior |
| - | - |
| `match: {}` | Matches every authenticated user |
| `match: { groups: [a, b] }` | Matches if the JWT's `groups` claim contains any of the listed groups. Case-sensitive: groups must match the IdP's exact casing. |
| `match: { email_domain: example.com }` | Matches the part after the last `@` in the JWT's `email` claim, case-insensitive. Accepts one domain per policy. |
| `match: { groups: [a], email_domain: example.com }` | Both conditions must match |

An authenticated user who matches no policy gets the gateway's defaults, which means every model in the catalog and no managed settings. Add a `match: {}` catch-all last if you want a guaranteed default policy.

Put organization-wide deny rules in the `match: {}` policy, because a group policy matches only users whose token carries that group.

> [!NOTE]
>
> The gateway keeps no user directory of its own. It authorizes each request from the user's IdP token, reading group membership from the token's `groups` claim and evaluating policies against it. There is no roster to enumerate and no accounts to pre-create, and therefore no SCIM endpoint, because there is nothing for SCIM to sync into.
>
> Manage users and groups in your IdP.
>
> Policy edits and group changes take different amounts of time to reach developers:
>
> * **Policy contents**: editing a policy and redeploying reaches connected Claude Code clients on their next managed-settings poll, within an hour, apart from the [changes that apply only at the next launch](/docs/en/server-managed-settings#fetch-and-caching-behavior)
> * **Group membership**: changing a user's group changes which policy matches them at the next [silent refresh](#session), within `session.ttl_hours`. A running Claude Code session gets the new policy's permission rules on its next managed-settings poll, up to an hour after that refresh.
>
> Claude Desktop follows [its own schedule](#when-a-policy-change-reaches-claude-desktop).

#### Apply every matching policy

To apply every policy that matches a user, down to the first `match: {}` policy, set `policy_mode: layered` beside `policies`. Requires Claude Code v2.1.316 or later on every gateway replica.

This example has one group that loses `WebFetch` and one that gains Opus:

```yaml theme={null}
managed:
  policy_mode: layered
  policies:
    - match: { groups: [no-web] }
      cli:
        permissions: { deny: ["WebFetch"] }
    - match: { groups: [opus-users] }
      cli:
        availableModels: [opus, sonnet]
    - match: {}
      cli:
        availableModels: [sonnet]
        enforceAvailableModels: true
```

The table shows what a user in both `no-web` and `opus-users` receives under the default, `first_match`, and under `layered`.

| Setting | `first_match` | `layered` |
| - | - | - |
| `availableModels` | `sonnet` | `opus`, `sonnet` |
| `enforceAvailableModels` | `true` | `true` |
| `permissions.deny` | `WebFetch` | `WebFetch` |

If you set `policy_mode: layered`, the gateway merges each matching policy onto the ones below it in the `policies` list, by these rules:

* **Allow-lists, single values, and blocks such as `sandbox`**: each comes whole from the first-listed matching policy that sets it, so two groups' `availableModels` lists don't add up.
* **Deny-lists and hook arrays**: these add up across every matching policy, so a user in two groups gets both groups' deny rules.
* **`env`, `modelOverrides`, and `skillOverrides`**: entries merge by name, and the first-listed matching policy that sets a name supplies its value.
* **`managedMcpServers`**: from gateway v2.1.321, servers add up by name, so after you upgrade the gateway, users can get more servers and the credentials in those servers' `headers`. If you set it to `{}` in a policy's `cli` or `code` block, that block takes no servers from the policies below it.
* **`desktop` keys except `managedMcpServers`**: these merge by [the rules for the base `desktop` block](#how-a-role-policy-inherits-the-base-desktop-block).

> [!WARNING]
>
> Policies can add up to looser rules than any one of them gives alone. For example, the `match: {}` policy sets `sandbox.enabled: true`, one group's policy sets `permissions.allow: ["Bash"]`, and another group's sets `sandbox.enabled: false`. A user in both groups receives `Bash` allowed with the sandbox off. In this case, list the policy that allows `Bash` first, and copy the `match: {}` policy's whole `sandbox` block into it.

##### Settings that `policy_mode: layered` refuses

With `layered`, the gateway refuses to start on some settings, including these:

* **A `!` pattern**: a [`!` negation](/docs/en/permissions#special-characters-and-negation) in a `Read` or `Edit` rule in any policy's `permissions.deny` or `permissions.ask` list, the `match: {}` policy's included
* **A limit on hooks outside the catch-all**: `disableAllHooks`, `allowedHttpHookUrls`, or `httpHookAllowedEnvVars` in any policy other than `match: {}`

#### Start sessions on a model the policy allows

If `availableModels` excludes Claude Code's default model, requests can fail with a `400` until the developer picks a listed model, for example with `/model`.

To fix this, set [`enforceAvailableModels: true`](/docs/en/model-config#enforce-the-allowlist-for-the-default-model) in the same `cli` block, then check which kind of entry the list has:

* **An alias such as `sonnet`, or a built-in ID such as `claude-sonnet-4-6`**: sessions start on one of those models, and the Default option in `/model` resolves to it
* **`best`**: replace it with `opus`, because the gateway doesn't match `best` to a model
* **No alias or built-in ID in the list**: sessions can keep starting on the built-in default, so also set [`model`](/docs/en/model-config#control-the-model-users-run-on) to one of the listed IDs in that policy's `cli` block

This policy lists one custom ID that [`models`](#models) defines, and starts sessions on that ID:

```yaml theme={null}
managed:
  policies:
    - match: { groups: [restricted-projects] }
      cli:
        availableModels: [restricted-claude-opus-4-8]
        enforceAvailableModels: true
        model: restricted-claude-opus-4-8
        env:
          ANTHROPIC_DEFAULT_OPUS_MODEL: restricted-claude-opus-4-8   # opus and Default resolve to the ID too
```

#### Matcher values that stop the gateway at boot

At boot, the gateway checks the `match` block of every policy and the [`admin_groups`](#admin) list. Any of these values stops the gateway with an error that names the field:

* An empty `groups` list
* An empty entry in `groups` or in `admin_groups`
* An empty `email_domain`
* An `email_domain` that contains `@`, whitespace, or a comma. The gateway trims the value and strips one leading `@` before this check. Write one bare domain, such as `example.com`.

Before v2.1.232, the gateway started with these values. A policy with an empty `email_domain` and no `groups` list then matched every authenticated user, and an empty `admin_groups` entry could grant admin access.

#### Choose `cli` or `code`

> [!WARNING]
>
> When a policy uses the `code` key, each of these stops the gateway from starting:
>
> * **Gateway version**: `code` requires Claude Code v2.1.296 or later on the gateway server. An earlier gateway refuses to start when it finds the key. Upgrade every replica before you add the key, and change `code` back to `cli` before you roll back to an earlier version.
> * **Mixed keys**: a file that has both `code` and `cli`, or its earlier spelling `settings`, stops the gateway at boot. Put every block under one key, in one edit.

A policy's Claude Code settings, such as a rule that denies reading `.env` files, go in a block under the `cli` or `code` key. `code` is the recommended key, and `cli` is the legacy key. Both keys take the same contents. The key decides where the settings are enforced:

* **`cli`**: the terminal, the VS Code and JetBrains extensions, and the Agent SDK. Under `cli`, Claude Desktop's Code tab gets the [derived settings](#claude-desktop-overlay), so a scoped rule such as `Read(./.env)` doesn't stop a user there.
* **`code`**: the same places, and Claude Desktop's Code tab can be covered too.

A file that uses `cli` works as it did, and a gateway that finds `cli` in a policy with a [`desktop`](#claude-desktop-overlay) key warns at boot and starts anyway. Switch to `code` so that the settings can also cover the Code tab.

Before you switch, read [Apply `code` settings in the Code tab](#apply-code-settings-in-the-code-tab). The policy needs a `desktop` key and users' machines need setup before the settings apply there, and web search turns off in Claude Desktop.

This policy puts the deny rule under `code`, with an empty `desktop` key:

```yaml theme={null}
managed:
  policies:
    - match: {}
      code:
        permissions: { deny: ["Read(./.env)"] }
      desktop: {}
```

When you switch, delete any `serve_to_desktop` line in the same edit that renames the blocks. Where an instruction names the `cli` block, use your `code` block.

`serve_to_desktop: true` is a legacy way to offer a policy's `cli` settings to the Code tab. It has no effect when Claude Desktop connects through [`bootstrapUrl`](#claude-desktop-overlay). While your policies use `cli`, a boot warning that names this key means those settings aren't reaching the Code tab:

* **To cover the Code tab**: switch to `code`, once users' machines meet the conditions in [Apply `code` settings in the Code tab](#apply-code-settings-in-the-code-tab)
* **To stay on `cli`**: set `serve_to_desktop: false` beside `cli` in a policy to silence the warning

#### What goes in `cli`

Each `code` or `cli` value is a complete Claude Code `managed-settings.json` document, the same schema you would deploy via MDM or `/etc/claude-code/managed-settings.json`, expressed here as YAML. The CLI applies the delivered document at the managed tier, above user and project settings, in place of server-managed settings. It therefore ignores the settings [restricted to OS-level policy sources](/docs/en/server-managed-settings#current-limitations), such as `policyHelper` and `wslInheritsWindowsSettings`.

The gateway validates each document against the CLI's settings schema at boot, so an unrecognized top-level key fails boot with an error naming every offending key. Deliberately open parts of the schema still accept arbitrary values, because newer clients may recognize entries the gateway's schema doesn't. These open keys include `env`, `pluginConfigs`, and keys nested under `permissions`.

Because validation uses the schema bundled with the gateway's installed version, putting a top-level settings key introduced by a newer Claude Code release into managed config requires upgrading the gateway first. Smoke-test a new policy on one client before rolling it out.

The full key reference is in [Claude Code settings](/docs/en/settings-reference#all-settings). The keys most operators reach for first:

```yaml theme={null}
managed:
  policies:
    - match: {}
      cli:
        # Model access (also enforced server-side at /v1/messages)
        availableModels: [claude-opus-4-8, claude-sonnet-4-6, claude-haiku-4-5]
        enforceAvailableModels: true              # Default resolves inside the list

        # Permission policy
        permissions:
          deny:
            - "WebFetch"
            - "Read(./.env)"
            - "Read(./secrets/**)"
          disableBypassPermissionsMode: disable   # blocks --dangerously-skip-permissions
        allowManagedPermissionRulesOnly: true     # limit which user/project permission rules apply

        # Environment pushed into the CLI process. DISABLE_UPDATES blocks
        # background and manual updates; DISABLE_AUTOUPDATER stops
        # background updates.
        env:
          DISABLE_UPDATES: "1"                    # pin versions via your own distribution

        # Org-wide hooks. Hook commands run on developer machines, not the
        # gateway, so the path must exist on every client OS in the policy.
        hooks:
          PostToolUse:
            - matcher: "Edit|Write"
              hooks:
                - { type: command, command: /usr/local/bin/audit-edit.sh }
```

| Key | Enforced by | Effect |
| - | - | - |
| `availableModels` | Gateway + CLI | Model allowlist. Also checked at `/v1/messages`, so a patched client can't bypass it. |
| [`deniedModels`](/docs/en/settings-reference#deniedmodels), [`availableModelsMatch`](/docs/en/settings-reference#availablemodelsmatch) | Gateway + CLI | [Block specific models or versions](/docs/en/model-config#block-specific-models-or-versions) that `availableModels` would otherwise permit. A blocked model is rejected with a `400` at `/v1/messages` and is left out of `/v1/models`. The gateway's own check requires Claude Code v2.1.299 or later on the gateway server. The CLI's check requires v2.1.283 or later on clients, and earlier clients ignore both keys. |
| `permissions.allow` / `.deny` | CLI | Tool and command rules. See [Permissions](/docs/en/permissions) and [what a Bash rule doesn't match](/docs/en/permissions#bash-rule-limits). |
| `permissions.disableBypassPermissionsMode` | CLI | Set to `disable` to block [`bypassPermissions`](/docs/en/permission-modes#skip-all-checks-with-bypasspermissions-mode), the mode that skips permission prompts, and the `--dangerously-skip-permissions` flag |
| `allowManagedPermissionRulesOnly` | CLI | Set to `true` to limit which [permission rules](/docs/en/settings-reference#allowmanagedpermissionrulesonly) from developers' settings apply. |
| `env` | CLI | Environment variables merged into the CLI process. Use for telemetry, auto-update, and model-name overrides. |
| `hooks` | CLI | Org-wide [hooks](/docs/en/hooks) |
| `managedMcpServers` | CLI | Remote MCP servers [provided to every matching developer](/docs/en/managed-mcp#provide-servers-through-managed-settings) alongside the servers they add themselves, `http` and `sse` only. See [MCP servers in a policy](#mcp-servers-in-a-policy). Requires Claude Code v2.1.259 or later on the gateway server and on clients. Earlier clients ignore the key. |

Because these settings arrive over the network, the CLI shows each developer a security approval dialog before applying settings such as the following:

* `hooks`
* `env` variables that require the developer's approval, such as proxy and base-URL variables, and the `OTEL_EXPORTER_OTLP_ENDPOINT` value that the gateway's [telemetry](#telemetry) settings push
* shell-execution settings such as `apiKeyHelper` and `statusLine`
* the sandbox binary settings `sandbox.bwrapPath`, `sandbox.socatPath`, and `sandbox.ripgrep`
* Sandbox settings that intercept traffic, inject credentials, or weaken isolation, such as `sandbox.network.tlsTerminate` and the proxy port settings. [Security approval dialogs](/docs/en/server-managed-settings#security-approval-dialogs) lists them all.

[Approval memory](/docs/en/server-managed-settings#approval-memory) covers how long an approval lasts and when the dialog appears again.

Claude Code applies some delivered `env` variables without showing the developer the approval dialog, such as model selection settings and numeric limits. Other delivered variables can require the developer's approval; a non-empty proxy, base-URL, or `OTEL_EXPORTER_OTLP_ENDPOINT` value always does. When a delivered variable needs approval, the dialog names it. [Environment variables and the approval dialog](/docs/en/server-managed-settings#environment-variables-and-the-approval-dialog) has the details, including four privacy toggles whose delivered value decides whether they need approval.

A [non-interactive run](/docs/en/server-managed-settings#security-approval-dialogs), such as `claude -p`, an Agent SDK session, or a session in Claude Desktop's Code tab, can't show the dialog. It applies the pushed settings for that run only and doesn't record them as approved, so the developer's next interactive session still shows the dialog.

If a developer declines, Claude Code exits that session rather than applying the policy. When you push a new hook, or any env var that triggers the dialog, to a broad policy, every matching developer therefore sees the dialog in their interactive sessions. A running interactive session shows it on the next hourly poll, and otherwise it appears at the developer's next interactive startup.

The `cli` key was named `settings` in earlier releases, and the gateway still accepts that spelling as an alias. For new deployments, use [`code`](#choose-cli-or-code).

#### Test a policy before deployment

To check a config file and its policies in CI or before you deploy, use `--check config`, which requires Claude Code v2.1.334 or later:

```bash theme={null}
claude gateway --config gateway.yaml --check config
```

Set each `${VAR}` the file references and provide each `${file:/path}` file. The check runs without a database.

#### Context window in terminal sessions

Terminal sessions signed in through `/login` use the 1M context window for Opus 4.7 and later, Sonnet 5 and later, Haiku 5.5, and the Fable models. By default, sessions compact near the [auto-compact window tuned for the model](/docs/en/model-config#compaction-near-400k-on-a-1m-model), which is 400K tokens on these models. To get these defaults on a machine that runs a version before v2.1.334, have the developer update:

* **Before v2.1.334**: sessions with the 1M window compacted at about 967K tokens
* **Before v2.1.287**: Claude Code treated the Opus and Fable models as having a 200K window unless the model ID ended in `[1m]`

To keep the full window in these sessions, put the [`modelSettings` entries for your organization](/docs/en/model-config#compaction-near-400k-on-a-1m-model) in the policy's `cli` block.

To have terminal sessions compact at the 200K boundary instead, set the [auto-compact window](/docs/en/model-config#set-the-auto-compact-window) in the policy's `env`:

```yaml theme={null}
managed:
  policies:
    - match: {}
      cli:
        env:
          CLAUDE_CODE_AUTO_COMPACT_WINDOW: "200000"
```

Claude Code applies this variable without showing the developer the approval dialog. The variable applies to every model, including model IDs that end in `[1m]`.

To turn off 1M context instead, set [`CLAUDE_CODE_DISABLE_1M_CONTEXT: "1"`](/docs/en/model-config#extended-context) in the same `env` block. Claude Code then treats every model as having a 200K window. In interactive sessions, each developer approves this variable in the [approval dialog](#what-goes-in-cli) before it takes effect.

> [!NOTE]
>
> Claude Code doesn't read an alias's `upstream_model` to size its context window. To give its model's window to an alias in `models` that Claude Code doesn't recognize, see [Correct the window for a gateway or custom model ID](/docs/en/model-config#correct-the-window-for-a-gateway-or-custom-model-id).

#### One-hour prompt cache

To request the one-hour [prompt cache TTL](/docs/en/prompt-caching#cache-lifetime) instead of the default five minutes, add these keys to a policy's existing [`code`, `cli`, or `settings` block](#choose-cli-or-code) and restart the gateway. The keys need Claude Code v2.1.242 or later on the gateway server and on clients.

`promptCacheTtl` covers the main conversation. `subagentPromptCacheTtl` is optional and covers subagents, workflows, and background requests. This example adds both to a `match: {}` policy keyed `cli`:

```yaml theme={null}
managed:
  policies:
    - match: {}
      cli:
        promptCacheTtl: 1h
        subagentPromptCacheTtl: 1h
```

> [!WARNING]
>
> Set the keys only if your upstreams offer the one-hour TTL for every model the gateway serves. If an upstream rejects the TTL, the request fails, and neither the gateway nor Claude Code retries it with the five-minute TTL. For Amazon Bedrock, check [supported models, regions, and limits](https://docs.aws.amazon.com/bedrock/latest/userguide/prompt-caching.html#prompt-caching-models).

To confirm `promptCacheTtl`, sign in to the gateway as a user the policy matches and [check which TTL your cache writes used](/docs/en/prompt-caching#choose-the-ttl-yourself). Pass `--model` to repeat the check for each model the gateway serves.

One-hour cache writes [cost more](/docs/en/prompt-caching#cache-lifetime) than five-minute writes. For [spend limits](/docs/en/claude-apps-gateway-spend-limits#how-requests-are-priced) to count that higher rate, you need v2.1.286 or later on the gateway server.

#### MCP servers in a policy

To provide MCP servers to the Claude Code clients a policy matches, set [`managedMcpServers`](/docs/en/managed-mcp#provide-servers-through-managed-settings) in that policy's `cli` block. You need Claude Code v2.1.259 or later on the gateway server and on clients.

The gateway checks each entry at boot with [the same rules Claude Code applies on the client](/docs/en/managed-mcp#what-an-entry-can-contain), and if an entry fails a check, the gateway refuses to start and names the entry.

If you write a `${VAR}` reference in `gateway.yaml`, the gateway resolves it from its environment at boot through [secret expansion](#secret-expansion) before it runs the entry checks, so every matching client receives the literal value and can read it. The [header guidance for provided servers](/docs/en/managed-mcp#provide-servers-through-managed-settings) applies to the expanded value.

#### Claude Desktop overlay

If your organization also deploys [Claude Desktop](/docs/en/desktop), the same gateway serves both clients. Point `bootstrapUrl`, in Claude Desktop's [managed configuration](https://claude.com/docs/third-party/claude-desktop/configuration), at `<listen.public_url>/user/bootstrap`. Claude Desktop derives the OAuth issuer from that URL, runs the same device-code sign-in against this gateway, and fetches its configuration from the response.

> [!NOTE]
>
> Requires Claude Code v2.1.203 or later on the gateway server, and an explicit opt-in: `/user/bootstrap` returns 404 unless the policy matching the user carries a `desktop` key. An empty `desktop: {}` opts a policy in, and a `desktop` key on the `match: {}` base layer opts in every policy that inherits it. The audit log records each request as `desktop_bootstrap.serve` or `desktop_bootstrap.denied`.

##### Settings the gateway derives for Claude Desktop

The gateway derives much of the bootstrap response from the matched policy's `cli` or `code` block and from top-level gateway config:

* The model list, from `availableModels`. The list leaves out models that the policy blocks with [`deniedModels` or `availableModelsMatch: exact`](#what-goes-in-cli). This filter requires Claude Code v2.1.299 or later on the gateway server. [Extended context in Claude Desktop](#extended-context-in-claude-desktop) covers each model's 1M context option
* Disabled tools, from bare tool-name `permissions.deny` entries. If you set `disabledBuiltinTools` in the policy's `desktop` block, the gateway serves the union of your value and the derived list, so you can disable more tools this way but can't re-enable one you disabled through `permissions.deny`
* The egress allowlist, from `sandbox.network.allowedDomains`. If you set `coworkEgressAllowedHosts` in the policy's `desktop` block, the gateway uses that value instead of the derived list. If the allowlist the gateway serves includes `*` and the gateway doesn't also serve Claude Desktop's [`allowedWorkspaceFolders`](https://claude.com/docs/third-party/claude-desktop/code#applied-as-managed-policy), Claude Desktop doesn't turn on the [Bash sandbox](/docs/en/sandboxing) in the Code tab
* An OTLP endpoint that points at the gateway itself, and the signed-in user's identity attributes. The gateway relays the exports it receives at that endpoint to your `forward_to` destinations. It includes the endpoint and the attributes when you set both [`telemetry.forward_to`](#telemetry) and `listen.public_url`.

  Claude Desktop exports every signal with one encoding: `http/protobuf`, or `http/json` when you set `OTEL_EXPORTER_OTLP_PROTOCOL` or one of its per-signal variants to `http/json` in the policy's `env`. Before Claude Code v2.1.261 on the gateway server, the response set `http/json` regardless, so a collector that accepts only protobuf rejected Claude Desktop's exports

To set `disabledBuiltinTools`, `coworkEgressAllowedHosts`, or Claude Desktop's own `managedMcpServers` setting in a policy's `desktop` block, you need Claude Code v2.1.232 or later on the gateway server. Claude Desktop's `managedMcpServers` takes an array value rather than an object.

The gateway omits keys with no Claude Desktop equivalent, such as `hooks` and scoped permission rules like `Bash(npm *)`, from the bootstrap response.

##### Apply `code` settings in the Code tab

Apart from [some provider and model variables](/docs/en/desktop#managed-settings), the Claude Code settings a policy holds under its [`code`](#choose-cli-or-code) key apply in Claude Desktop's Code tab when all of these hold:

1. The policy also has a `desktop` key, and an empty `desktop: {}` counts
2. Claude Desktop is version 2.9939.2 or later
3. The Claude Code managed settings on the machine that runs the session [name this gateway](#client-side-managed-settings). Over SSH, that machine is the remote host.
4. That machine reaches the gateway over HTTPS on a private network

Deploy the [client-side managed settings](#client-side-managed-settings) to those machines before you rename `cli` to `code`. When the first two conditions hold and either of the last two fails, a user the policy matches gets one of these results:

* **Over HTTPS, where Claude Desktop bundles Claude Code v2.1.296 or later**: the Code tab doesn't start, and the reply to the user's prompt says why
* **Over HTTPS, where Claude Desktop bundles an earlier version**: the Code tab starts without your `code` settings, and nothing in the session says so
* **Over plain HTTP**: the Code tab starts without your `code` settings, whichever version Claude Desktop bundles

When a proxy in front of the gateway answers `/managed/settings` with its own 404, the Code tab also starts without your `code` settings, including on a machine that meets all four conditions.

In a policy that has a `desktop` key, a `code` block that holds settings turns off the WebSearch tool in Cowork, Chat, and the Code tab. For MCP servers, see [Where `managedMcpServers` applies](/docs/en/managed-mcp#where-managedmcpservers-applies).

##### Set Claude Desktop settings directly

Add the optional `desktop` block alongside `cli` to set Claude Desktop settings directly. Write settings from Claude Desktop's [managed configuration reference](https://claude.com/docs/third-party/claude-desktop/configuration) as flat key names. Leave out keys Claude Desktop reads only from MDM or local files, such as `bootstrapUrl`; the gateway rejects them at boot.

This example sets three Claude Desktop keys for the `eng-contractors` group alongside its `cli` settings:

```yaml theme={null}
managed:
  policies:
    - match: { groups: [eng-contractors] }
      cli:
        availableModels: [claude-sonnet-4-6]
        enforceAvailableModels: true
      desktop:
        isLocalDevMcpEnabled: false
        disableAutoUpdates: true
        banner: { enabled: true, text: "Contractor build: internal use only" }
```

##### What the gateway rejects at boot

The gateway fails at boot when a `desktop` block contains:

* A recognized key whose value Claude Desktop would reject or silently drop, such as an empty value.
* A key the gateway computes itself: the inference connection, the model list, and the OTLP relay. Configure those through [`upstreams`](#upstreams), [`models`](#models), and the [`telemetry`](#telemetry) section's `forward_to`.
* A legacy alias of a current key.
* From v2.1.300, any key whose name starts with `selfHosted`, such as the keys for a self-hosted session host. Remove these keys before you upgrade the gateway to v2.1.300 or later.

Before v2.1.232, the gateway accepted a fixed list of 11 feature-gate keys, such as `chatTabEnabled` and `disableAutoUpdates`, and rejected every other key at boot. Before v2.1.227, the gateway also rejected `chatTabEnabled` and `chatAdvancedFileAnalysisEnabled` at boot.

##### Keys the gateway doesn't know

On a gateway running Claude Code v2.1.295 or later, most keys from a newer Claude Desktop release need no gateway upgrade. On v2.1.321 or later, neither do most new sub-keys inside a known key.

Some keys and values still fail at boot, such as these:

* A new choice in a known key's fixed list of values.
* A likely typo of a key you can set in a `desktop` block, such as `disable_auto_updates` for `disableAutoUpdates`. The error suggests a name.

In each case, if the name or value is real in a newer Claude Desktop release, [upgrade the gateway](/docs/en/claude-apps-gateway-deploy#upgrades) to the latest release. Otherwise correct or remove it. To find out before you deploy, [test the policy](#test-a-policy-before-deployment).

##### Keys that need a later gateway or Claude Desktop version

These `desktop` keys and values need a minimum Claude Code version on the gateway server:

| Gateway server | Keys and values |
| - | - |
| v2.1.260 or later | `userPluginMarketplacesEnabled` and `userPluginUploadsEnabled` |
| v2.1.281 or later | `blockReadsOutsideWorkingDirectories`, `disableBypassPermissionsMode`, `configRecheckIntervalMinutes`, `sshClientPath`, the `required` value of `microsoftAuthBroker`, and the `continuousAccessEvaluation` field of a Microsoft 365 `managedMcpServers` entry |
| v2.1.293 or later | [`sshTransport`](https://claude.com/docs/third-party/claude-desktop/configuration#sshtransport) |

Claude Desktop's [managed configuration reference](https://claude.com/docs/third-party/claude-desktop/configuration) lists the release that first reads each key. Update Claude Desktop on members' machines before you rely on settings such as these:

* **`userPluginMarketplacesEnabled` and `userPluginUploadsEnabled`**: need Claude Desktop 1.37937.0 or later
* **`microsoftAuthBroker: required`**: releases that predate the `required` value read it as `disabled`, so set it only after every member's Claude Desktop supports it
* **`orgPluginSettings`**: releases before 1.15200.0 ignore the array form that the gateway serves and enforce no plugin tool policy

##### How a role policy inherits the base `desktop` block

The gateway fills in keys a policy's `desktop` block doesn't set from the `match: {}` catch-all's `desktop` block, the same way it fills in a policy's `cli` block from the base. If you set `disabledBuiltinTools` or `builtinToolPolicy` in both the base and a role policy, the gateway keeps the base's restriction:

* `disabledBuiltinTools`: the gateway uses the union of the base's list and the policy's list
* `builtinToolPolicy`: if you set a tool to a value other than `allow` in the base, the gateway keeps that value even if you set `allow` for the same tool in a role policy

For every other key, if you set it in the role policy, the gateway uses the role policy's value. The gateway replaces an array or a nested object such as `banner` whole, so if you set `banner.text` in a role policy, the gateway omits the base's `banner.backgroundColor` value. Under `policy_mode: layered`, the `managedMcpServers` key follows [its own merge rule](#apply-every-matching-policy).

##### When a policy change reaches Claude Desktop

After you redeploy the gateway with a changed policy, Claude Desktop applies most settings only when it next starts:

* **Closed**: Claude Desktop fetches the bootstrap response when it starts, so the change applies from the next start
* **Open**: Claude Desktop checks for a changed response every 10 minutes by default and applies a few settings without a restart. For the rest, such as [`skillCreationEnabled`](https://claude.com/docs/third-party/claude-desktop/configuration#skillcreationenabled), the user sees a **Relaunch Claude Desktop** card in the sidebar and keeps the previous configuration until they restart the app. After 24 hours by default, Claude Desktop shows a restart dialog and restarts on its own after 2 minutes of inactivity

To shorten the 24 hours, set [`relaunchEnforcementHours`](https://claude.com/docs/third-party/claude-desktop/configuration#relaunchenforcementhours) in the policy's `desktop` block. You need Claude Code v2.1.260 or later on the gateway server and Claude Desktop 1.40609.0 or later on members' machines. With `0`, the dialog appears as soon as Claude Desktop finds the change.

#### Extended context in Claude Desktop

If you serve [Claude Desktop](#claude-desktop-overlay) from the gateway, its model picker offers a 1M context option for each listed model that can run with a 1M context window. These include Claude Opus 4.6 and later, Claude Sonnet 4.6 and later, and the Fable models. The option is the model's `[1m]` variant, which [Extended context](/docs/en/model-config#extended-context) describes. You need Claude Code v2.1.284 or later on the gateway server.

A [`models`](#models) entry gets no 1M option when:

* An upstream that can serve the entry maps it to a model without 1M support, including an upstream the gateway reaches only on failover
* Neither its `id` nor any of its `upstream_model` values names a Claude model, such as a custom alias routed to an application inference profile ARN

To change what the picker offers, use one of these:

* **Show only the 1M option**: set [`modelPrefer1mContext`](https://claude.com/docs/third-party/claude-desktop/configuration#modelprefer1mcontext) to `true` in the policy's `desktop` block. You need Claude Desktop 2.31226.0 or later on members' machines.
* **Offer the option by hand**: do this if your gateway server runs a version older than v2.1.284, or an entry names no Claude model. List the model twice in `models`, once with its plain ID and once with `[1m]` appended, both with the same `upstream_model` map. Claude Desktop shows the pair as one model with a 1M option. The gateway serves a `[1m]` entry without checking it, so add one only for a model your upstreams serve at 1M.

This example lists a custom alias and its `[1m]` variant, both routed to an application inference profile, and sets `modelPrefer1mContext`:

```yaml theme={null}
models:
  - id: corp-sonnet
    upstream_model:
      bedrock: arn:aws:bedrock:us-east-2:123456789012:application-inference-profile/sonnet-5-prod
  - id: corp-sonnet[1m]
    upstream_model:
      bedrock: arn:aws:bedrock:us-east-2:123456789012:application-inference-profile/sonnet-5-prod

managed:
  policies:
    - match: {}
      desktop:
        modelPrefer1mContext: true
```

##### Remove the 1M option

To remove the option from the picker, set `CLAUDE_CODE_DISABLE_1M_CONTEXT: "1"` in the `env` block under the policy's `cli` key. If you also listed an entry whose `id` ends in `[1m]`, the gateway still serves it, so delete that entry too.

The variable also reaches the terminal sessions of developers the policy matches. For what it changes there, see [Extended context](/docs/en/model-config#extended-context).

#### Reject most programs other than Claude Code

To have the gateway reject most programs other than Claude Code, set `require_loaded_settings: true` beside `policies`. The gateway then returns `403` for model requests without a header that Claude Code sends once it has loaded your managed settings. Requires at least one policy with Claude Code settings, and Claude Code v2.1.340 or later on every gateway replica.

A program that copies the header gets through. The gateway checks only developers who match a policy with Claude Code settings. If you add a policy to check more developers, copy into it the deny rules, hooks, and other settings you need from developers' [MDM or `managed-settings.json` policy](/docs/en/managed-settings#where-each-mechanism-stores-the-policy). When the gateway delivers settings, Claude Code by default [ignores most keys in those sources](#precedence-with-other-managed-sources).

To avoid disrupting your developers' work, complete these steps in order before you turn the setting on:

1. Have developers update Claude Code to v2.1.340 or later.
2. Have developers update Claude Desktop to v18.57950.0 or later, and [serve its configuration from this gateway](#claude-desktop-overlay).
3. Add `CLAUDE_CODE_GATEWAY_HINT_HEADERS: "1"` to `env` in each policy with Claude Code settings. Then wait an hour so that open sessions load it. Developers on Claude Code before v2.1.340 see a prompt to approve this variable, and Claude Code exits if they decline.
4. Tell developers that `claude plugin eval` stops working.

#### Precedence with other managed sources

Claude Code sessions that use a [gateway sign-in](/docs/en/claude-apps-gateway#ci-pipelines-and-remote-machines), including non-interactive `claude -p` runs and Agent SDK sessions, receive the gateway's policies. If the gateway is unreachable at startup, signed-in sessions exit with an error.

If a device also has an MDM-delivered policy or a local `managed-settings.json`, gateway-delivered settings rank first. When the gateway delivers settings, Claude Code by default ignores most keys in those local sources.

Each of the other sources has its own rule:

* **MDM policy or `managed-settings.json`**: see [when the local sources apply](/docs/en/managed-settings#precedence-within-the-managed-tier) and the [keys Claude Code reads from every admin source](/docs/en/managed-settings#keys-read-from-every-admin-source), such as the sandbox lock keys, `forceRemoteSettingsRefresh`, and `env`
* **Embedding hosts such as [Claude Desktop](/docs/en/desktop)**: a host can supply policy through the SDK `managedSettings` option. See [when Claude Code applies it](/docs/en/managed-settings#parent-settings-from-embedding-hosts) and [how to restrict it with the `allowManaged*Only` locks](/docs/en/claude-apps-gateway#restrict-parent-settings).

### `telemetry`

The CLI sends metrics, logs, and, when enabled, traces to the gateway, which relays them verbatim to each configured destination. The exports use OpenTelemetry Protocol (OTLP) over HTTP. To skip the relay and have sessions export straight to your collector, [name the collector in a policy](#export-directly-to-your-collector). See [Monitoring usage](/docs/en/monitoring-usage) for the metrics and events the CLI emits.

#### Identity attributes in telemetry

In sessions signed in through `/login`, the CLI stamps each export with the authenticated user's identity, read from the gateway-issued JWT: the `user.id`, `user.email`, and `user.groups` attributes. Events that Claude Code logs before the developer signs in [don't carry this identity](/docs/en/monitoring-usage#standard-attributes).

[Claude Desktop](#claude-desktop-overlay) and Cowork sessions signed in through the gateway stamp their telemetry with `user.email` and `user.groups` alongside `enduser.id`, so you can cover terminal, Desktop, and Cowork usage with one query on `user.email` or `user.groups`. `user.groups` is the comma-separated IdP group list.

Desktop and Cowork telemetry also carries `enduser.sub`, the `sub` claim your identity provider issues for the user, which stays the same when a user's email changes. Terminal sessions stamp the same value under `user.id`, so a query that matches `enduser.sub` against terminal `user.id` covers one user's terminal, Desktop, and Cowork usage together. On Desktop and Cowork exports, `user.id` is an anonymous identifier, not the subject.

Like all OpenTelemetry data from Claude Code, these attributes go only to destinations your organization configures, never to Anthropic.

If a user's group list is longer than 255 characters once percent-encoded, or a group name contains a comma or equals sign, the gateway leaves `user.groups` off that user's Desktop and Cowork telemetry rather than truncating it. That user's terminal sessions still carry the full list.

The gateway leaves `enduser.sub` off when the subject is longer than 255 characters once percent-encoded, or contains a space, a character outside printable ASCII, or one of `,` `;` `=` `\` `"` `%`. That user's Desktop and Cowork telemetry keeps its other attributes.

To get these attributes on Desktop and Cowork telemetry, you need:

* **`user.email` and `user.groups`**: Claude Code v2.1.265 or later on the gateway server. `user.groups` also needs Claude Desktop 1.24012 or later on each developer's machine.
* **`enduser.sub`**: Claude Code v2.1.274 or later on the gateway server

#### Set telemetry destinations

To relay telemetry to your collectors, list each one under the `telemetry.forward_to` key.

This example sends metrics to two destinations:

```yaml theme={null}
telemetry:
  forward_to:
    - url: https://otel-collector.internal.example.com
      headers:
        Authorization: ${OTLP_TOKEN}
      # Per-signal opt-in. Default: metrics only.
      metrics: true
      logs: false
      traces: false
    - url: https://otlp.vendor.example.com   # no /v1/metrics: the gateway appends the signal path
      headers:
        api-key: ${VENDOR_API_KEY}
```

> [!WARNING]
>
> Each destination opts into `metrics`, `logs`, and `traces` independently, and the default is metrics only. The signals differ in sensitivity:
>
> * **Metrics**: aggregate counters such as token counts, cost, and session counts
> * **Logs and traces**: can carry full Bash commands, tool inputs, and file paths, covering anything Claude Code does on a developer's machine
>
> Enable logs and traces only on destinations with the access controls and retention policy that data warrants.

Without a `forward_to` destination for a signal, the gateway accepts and discards it. If developers already export Claude Code telemetry to one of your collectors, add it as a `forward_to` destination so it keeps receiving their data after they sign in. Enable logs or traces on it if they export those.

Both protobuf and JSON OTLP encodings are relayed, and any OpenTelemetry-compatible backend works as a destination.

Each `forward_to` URL must use `https://`, with one exception for a collector on the gateway's own loopback interface:

* `http://localhost:<port>` passes config validation, but the [SSRF guard](/docs/en/claude-apps-gateway-deploy#threat-model-summary) blocks every export with `ECONNREFUSED_SSRF` unless you set `CLAUDE_GATEWAY_ALLOW_LOOPBACK=1` in the gateway's environment
* `http://127.0.0.1:<port>` or `http://[::1]:<port>` fails boot unless that variable is set

For an in-cluster collector, expose it over HTTPS at its own internal address, or run it as a sidecar with the variable set.

When `HTTPS_PROXY` is set, the gateway sends exports through that proxy.

To reach an internal collector directly, add it to `NO_PROXY` by hostname or by a domain with a leading dot such as `.internal.example.com`, which requires Claude Code v2.1.277 or later on the gateway server. Make sure the gateway can reach the collector without the proxy. An entry without a leading dot matches only that exact name, not names under it. CIDR ranges don't match.

With [proxy-only egress](#proxy-only-egress) turned on, allow the collector in the proxy instead, since any `NO_PROXY` entry keeps proxy-only egress off.

#### Telemetry settings on developer machines

Telemetry is off in the CLI by default. When you set both `telemetry.forward_to` and `listen.public_url`, the gateway turns it on for connected clients by pushing six environment variables through `/managed/settings`:

* `CLAUDE_CODE_ENABLE_TELEMETRY=1`
* `OTEL_METRICS_EXPORTER`, `OTEL_LOGS_EXPORTER`, and `OTEL_TRACES_EXPORTER`, each set to `otlp` if at least one `forward_to` destination enables that signal and to `none` otherwise
* `OTEL_EXPORTER_OTLP_ENDPOINT=<public_url>`
* `OTEL_EXPORTER_OTLP_PROTOCOL=http/protobuf`

When you [add your own labels](#add-your-own-labels), the gateway also pushes `OTEL_RESOURCE_ATTRIBUTES`.

Before Claude Code v2.1.265 on the gateway server, the gateway pushed all three exporter selectors as `otlp`, including for signals no destination opted into.

Developers signed in through `/login` can't redirect exports with their own OTEL configuration:

* **Locally set variables**: Claude Code applies the pushed variables at the managed tier, so each one overrides the value a developer sets for it locally.
* **Locally configured endpoints**: with OTLP/HTTP export enabled, the CLI ignores any locally configured endpoint, whether or not the gateway pushed the telemetry variables. Its exports go to the gateway unless a policy [names your collector as the endpoint](#export-directly-to-your-collector).

[Traces](/docs/en/monitoring-usage#traces-beta) also require `CLAUDE_CODE_ENHANCED_TELEMETRY_BETA=1` on each client. Set it in a managed policy's `env` block, since the gateway doesn't push it. Developers approve it in the same [security approval dialog](#managed) that the pushed endpoint already triggers.

Set it to `1` only in the policies whose groups you want traced. A policy that doesn't set it inherits the value from your `match: {}` catch-all policy if that policy sets one, per the [merge rules](#managed). To keep a group's clients from sending traces even when a developer sets the variable locally, set it to `0` in that group's policy.

#### Send cumulative metrics

If your collector accepts only cumulative metrics, set [`OTEL_EXPORTER_OTLP_METRICS_TEMPORALITY_PREFERENCE`](/docs/en/monitoring-usage#common-configuration-variables) to `cumulative`. Claude Code sends delta metrics by default, and the gateway relays them without converting them. Set the variable where each kind of session reads it:

* **Terminal sessions**: in the `env` block under a policy's [`cli` or `code` key](#choose-cli-or-code)
* **Cowork sessions that [run on the user's machine](/docs/en/managed-settings#where-and-when-a-policy-applies)**: in the `env` block of the [client-side managed settings](#client-side-managed-settings) on that machine
* **Code tab sessions under a `code` policy**: in the policy's `env` block, once you meet the [conditions for `code` settings to apply](#apply-code-settings-in-the-code-tab)
* **Code tab sessions under a `cli` policy**: in the `env` block of the client-side managed settings on the machine that runs the session. Over SSH, that's the remote host.

If you add the variable to a machine's managed settings, also set [`parentSettingsBehavior: "merge"`](/docs/en/claude-apps-gateway#set-the-opt-in) in the highest-priority source on that machine. Otherwise, Code tab sessions under a `cli` policy lose the [egress allowlist](#claude-desktop-overlay), and they and Cowork sessions lose other policy that Claude Desktop passes as [parent settings](/docs/en/managed-settings#let-an-embedding-host-add-policy).

#### Add your own labels

To put fixed labels such as `service.namespace` or `deployment.environment.name` on the telemetry of sessions signed in through the gateway, set `telemetry.resource_attributes`. Each label is an OpenTelemetry resource attribute, and every destination receives the same labels.

Sessions get the labels only when you also set `telemetry.forward_to` and `listen.public_url`. This example adds two labels:

```yaml theme={null}
telemetry:
  forward_to:
    - url: https://otel-collector.internal.example.com
  resource_attributes:
    service.namespace: claude
    deployment.environment.name: prod
```

The gateway refuses to start when a label breaks a rule, and the startup error names the label. The rules include:

* **Names**: don't use a reserved name in any letter case. The reserved names are everything that starts with `user.`, `enduser.`, or `identity.`, plus `service.name`, `service.version`, `claude.deployment_mode`, `host.arch`, `os.type`, `os.version`, and `wsl.version`.
* **Values**: use printable ASCII with no spaces and none of `, ; = \ " %`, and quote a number, `true`, or `false`

You need Claude Code v2.1.281 or later on every gateway replica to set `telemetry.resource_attributes`.

If you set `OTEL_RESOURCE_ATTRIBUTES` in a policy's `env` block, terminal sessions that policy matches get that value instead of the labels.

Claude Code also copies each label onto every metric data point, so you can filter metrics by it in a backend that doesn't index resource attributes. To turn that copy off, see [Metrics cardinality control](/docs/en/monitoring-usage#metrics-cardinality-control).

#### Authenticate exports with Google Cloud credentials

To relay telemetry straight to Google Cloud, have the gateway authenticate its exports with Google Cloud credentials. Requires Claude Code v2.1.284 or later on the gateway server.

1. Make Application Default Credentials available on the gateway server, and give the account behind them [the roles that Google's Telemetry API needs](https://docs.cloud.google.com/stackdriver/docs/otlp/overview#auth), such as `roles/telemetry.writer`.
2. In a [`telemetry.forward_to`](#telemetry) destination, set the `auth` field to `{ google: {} }` and the `url` field to Google's OTLP host, `telemetry.googleapis.com`, with `https://` in front.
3. Under [`telemetry.resource_attributes`](#add-your-own-labels), set `cloud.region`, `service.instance.id`, and `gcp.project_id` as labels. Google requires a location and an instance for metrics.

#### Group changes during an open session

Terminal sessions put `user.groups` on the OTLP resource and again on each metric data point and event. If a developer's groups change while a session is open, data points and events for usage after the next [silent refresh](#session) carry the new groups. The resource keeps the old groups until the developer restarts Claude Code, so group by the attribute on the data point or event.

If you turn on `resource_to_telemetry_conversion` in the OpenTelemetry Collector's Prometheus remote write exporter, the exporter replaces each data point's `user.groups` with the resource's, so every data point shows the old groups. To keep the data point's value, delete `user.groups` from the resource ahead of that exporter.

This OpenTelemetry Collector `resource` processor deletes the attribute in the pipelines that list it:

```yaml theme={null}
processors:
  resource/drop-user-groups:
    attributes:
      - key: user.groups
        action: delete
```

After you add `resource/drop-user-groups` to the metrics pipeline's `processors`, each series carries the `user_groups` label from its own data point.

#### Export directly to your collector

To have sessions signed in through `/login` send telemetry straight to your collector instead of through the relay, set `OTEL_EXPORTER_OTLP_ENDPOINT` to the collector's `https://` base URL in the `env` block of a [managed policy](#managed). Claude Code appends `/v1/metrics`, `/v1/logs`, or `/v1/traces` to the URL you set, such as `https://otel-collector.example.com:4318`, and exports each signal there over OTLP/HTTP. Requires Claude Code v2.1.265 or later on each developer's machine. Earlier clients export through the relay.

To authenticate to the collector, set `OTEL_EXPORTER_OTLP_HEADERS` in the same `env` block. Sessions never send the developer's gateway session token to a collector named this way.

When you add or change this endpoint in a policy, Claude Code asks each developer to approve it in the [security approval dialog](#managed) before applying it in an interactive session.

Claude Code checks the endpoint before it exports a signal directly, and keeps that signal on the relay when a check fails. The checks include:

* The endpoint comes from the gateway itself. If you set the same variable in an MDM profile or a local `managed-settings.json`, exports stay on the relay.
* The URL uses `https://`, or `http://` to a loopback address
* The URL resolves to a path ending in `/v1/<signal>`, with no query or fragment. Claude Code uses a per-signal variable such as `OTEL_EXPORTER_OTLP_METRICS_ENDPOINT` as written, so include the full path there.
* The URL isn't the gateway's own host. An endpoint addressed to the gateway keeps the relay path and its session token.
* [`otelHeadersHelper`](/docs/en/settings-reference#otelheadershelper) isn't set in any settings source, by you or the developer

To turn export on, set these variables in the same `env` block:

* **The gateway [pushes the telemetry variables](#telemetry-settings-on-developer-machines)**: they cover enablement, selectors, and protocol. Set an `OTEL_*_EXPORTER` selector to `otlp` yourself only for a signal that no `forward_to` destination enables. Your endpoint overrides the pushed `<public_url>` value.
* **The gateway doesn't push them**: set `CLAUDE_CODE_ENABLE_TELEMETRY=1`, the `OTEL_*_EXPORTER` selectors, and `OTEL_EXPORTER_OTLP_PROTOCOL=http/protobuf`.

When the developer signs out, or signs in to a different gateway, exports to the collector stop and Claude Code drops each remaining batch rather than sending it.

#### When a destination fails

The gateway doesn't buffer, retry, or store telemetry, so it drops an export that doesn't reach a destination. The gateway logs a warning when a destination fails, and the exporting client receives a success response either way.

### HTTP tuning

Four optional top-level blocks, `access_control`, `limits`, `timeouts`, and `rate_limits`, tune the HTTP surface. The defaults suit most deployments.

| Block | Key | Default | Description |
| - | - | - | - |
| `access_control` | `allow_cidrs` / `deny_cidrs` | empty | Inbound IP allow/deny by client address, after `trusted_proxies` resolution. `deny_cidrs` is checked first; a client it matches is rejected even if `allow_cidrs` also matches. If `allow_cidrs` is non-empty the gateway is default-deny. `/healthz` and `/readyz` are exempt from `allow_cidrs`. When a trusted proxy sends an `X-Forwarded-For` entry that isn't an IP address, the real client is unknown and the gateway logs a warning once naming what to check. Where either list applies to the request, it refuses it with `403` and audit reason `xff_unparseable`. Where neither does, it serves the request and uses the proxy's own address as the client IP for per-IP rate limits and audit. |
| `limits` | `max_request_bytes` | 32 MiB | Max inbound request body; oversize requests get `413` before the body is buffered. Raise for large file or image requests. |
| `limits` | `max_request_header_bytes` | unset | Lowers the gateway's 256 KiB limit on a request's total headers. A request over the limit returns `431`, and a value above 256 KiB has no effect. If developers get `431` after signing in, see [Request headers too large after sign-in](/docs/en/claude-apps-gateway-deploy#request-headers-too-large-after-sign-in). |
| `limits` | `max_url_length` | unset | When set, an over-long URL returns `414` |
| `timeouts` | `upstream_ttfb_ms` | 120000 | Max wait for the upstream's response headers (time to first byte). The response body then streams with no wall-clock cap. If the key is unset, the default applies to `provider: anthropic` upstreams, and on every other provider the gateway waits up to one hour for the response to start. To shorten that wait, see [Multiple upstreams](#multiple-upstreams). |
| `rate_limits` | `device_authorization.max` / `.window_seconds` | 30 / 600 | Per-IP rate limit on the unauthenticated device-authorization endpoint. Raise for a large org behind a shared egress IP or NAT. [Large rollouts](/docs/en/claude-apps-gateway-deploy#large-rollouts) shows how to size it. These limits apply only to the device-grant sign-in flow, not to `/v1/messages` inference. See [User-code brute-force resistance](/docs/en/claude-apps-gateway-deploy#user-code-brute-force-resistance). |
| `rate_limits` | `device_verify.max` / `.window_seconds` | 10 / 600 | Per-IP rate limit on `user_code` submissions at `/device`. It is what stops someone from guessing another developer's code. [Large rollouts](/docs/en/claude-apps-gateway-deploy#large-rollouts) shows how far to raise it. |

If you leave both `access_control` lists empty, which is the default, the gateway serves any client address, so only your network restricts who can reach it. That matters because a gateway can push [managed settings](#managed) that run commands on developer machines.

To refuse clients from outside your network, set `allow_cidrs` to these private ranges, plus any other internal ranges your developers connect from:

* **IPv4**: `10.0.0.0/8`, `172.16.0.0/12`, `192.168.0.0/16`, `100.64.0.0/10`, and `127.0.0.0/8`
* **IPv6**: `::1/128` and `fc00::/7`

While `allow_cidrs` is empty, the gateway watches for requests from outside the private ranges above, without changing how it answers them:

* **Once per process**: when it serves such a request, the gateway logs a warning and emits an [`access.public_client` audit event](/docs/en/claude-apps-gateway-deploy#logs) carrying the client IP.
* **Not counted as public**: link-local addresses, `169.254.0.0/16` and `fe80::/10`.
* **Not checked**: health probes to `/healthz` and `/readyz`, which the gateway answers before this check runs.

Both signals use the client address as the gateway resolves it. If a load balancer, port-forward, or tunnel relays traffic and isn't listed in `listen.trusted_proxies`, the gateway sees the relay's address, which is usually private, so neither the runtime warning nor a private allow list catches traffic relayed through it.

If the relay [belongs in `listen.trusted_proxies`](#listen), list it there. Keep the gateway and everything in front of it unreachable from the public internet regardless.

### `load_test_mode`

The `load_test_mode` block lets you load test a gateway without calling a model provider. While it's on, the gateway builds and signs each provider request as usual, discards it instead of sending it, and streams a canned reply back through its normal response path. The reply is filler text that begins with a sentence saying it is canned.

Requires Claude Code v2.1.282 or later on the gateway server. An earlier gateway refuses to start when it finds the key. Upgrade every replica before you add the block, and remove the block before you roll back.

The example below turns the mode on with the defaults, a reply of roughly 750 tokens of text streamed over about 10 seconds:

```yaml theme={null}
load_test_mode:
  enabled: true
  reply_tokens: 750     # roughly how many tokens of text each canned reply carries
  reply_seconds: 9.5    # how long a streamed reply takes
```

| Field | Required | Description |
| - | - | - |
| `enabled` | Yes | `true` turns the mode on. `false` keeps your numbers in the file with the mode off. The gateway refuses to start if the block is present without it. |
| `reply_tokens` | No | Default `750`. Roughly how many tokens of text each canned reply carries, a whole number from 1 to 100000. |
| `reply_seconds` | No | Default `9.5`. How long a streamed reply takes, from 0 to 600. `0` sends the whole reply at once. A reply to a non-streaming request always comes back at once. |

A load test in this mode covers the gateway, your Postgres, and everything in front of the gateway. It doesn't cover the provider's limits, speed, and network path, or the wait at each replica's [limit on concurrent upstream requests](/docs/en/claude-apps-gateway-deploy#concurrent-upstream-requests). A replica still logs the `client requests are open` warning when more requests are open than that limit, the point where production requests start to wait.

No model request is sent to the provider, so a replica's CPU per request is an estimate and reads lower than production, which also encrypts its traffic to the provider. Confirm a replica count with a small pilot against the real provider. Before v2.1.283, the estimate reads much lower.

While the mode is on, a request can carry an `x-load-test-user` header holding a whole number of up to seven digits. The gateway counts each number as a separate developer, with the email and groups of the developer whose token came with the request.

Give the load-test deployment its own empty database, because the gateway refuses to start with the mode on against a database in which any developer has already spent anything.

> [!WARNING]
>
> Never turn this on for a gateway that developers use. Every request gets the canned reply and no model is called. The gateway logs a `load_test_mode is on` warning at boot and marks each `inference` [audit event](/docs/en/claude-apps-gateway-deploy#logs) with `load_test: true` while the mode is on.

## Complete example

This example sets the core sections and leaves the [HTTP tuning blocks](#http-tuning) at their defaults. Copy it, delete what you don't need, and fill in your values.

```yaml gateway.yaml theme={null}
# Run with:
#   claude gateway --config gateway.yaml
#
# Operational log verbosity is controlled by the CLAUDE_GATEWAY_LOG_LEVEL
# environment variable (debug | info | warn | error; default info). debug
# also logs the claim names in each id_token, for groups_claim diagnosis.
# It does not affect audit events, which are always emitted.
# Set CLAUDE_GATEWAY_LOG_FORMAT=json to write operational log lines as JSON
# objects with severity, time, and message.

listen:
  host: 0.0.0.0
  port: 8080
  public_url: https://claude-gateway.internal.example.com
  # Omit the tls block when running behind a TLS-terminating ingress.
  # tls:
  #   cert: /certs/gateway.crt
  #   key: /certs/gateway.key
  # trusted_proxies:
  #   - <your-proxy-source-ranges>

oidc:
  issuer: https://example.okta.com
  client_id: 0oa1example2
  client_secret: ${OIDC_CLIENT_SECRET}
  allowed_email_domains:
    - example.com
  # Required when the issuer is the Okta org server, whose id_tokens
  # can omit email and groups; the gateway fills them from /userinfo.
  userinfo_fallback: true
  # allowed_groups: [claude-code-users]
  # Okta emits groups only when the `groups` scope is requested and the
  # app's groups claim filter allows them. The contractors policy below
  # matches on groups, so the scope is requested here.
  scopes: [openid, profile, email, offline_access, groups]
  # extra_auth_params: { access_type: offline, prompt: consent }  # Google
  # groups_claim: groups          # Entra app roles: use `roles`
  # email_claim: email

session:
  jwt_secret: ${GATEWAY_JWT_SECRET}   # openssl rand -base64 32
  # ttl_hours: 1

store:
  postgres_url: ${GATEWAY_POSTGRES_URL}
  # max_connections: 5
  # connect_timeout_seconds: 5
  # readiness_grace_seconds: 300   # keep passing the readiness check through a database failover

# Notice shown at sign-in. Anyone who can reach the gateway can read it.
# login_notice: This gateway is for Example Corp staff. For access questions, email it-help@example.com.

# Enables /v1/organizations/spend_limits (mirrors the Anthropic Admin API)
# and per-developer spend enforcement on /v1/messages. Omit to disable.
# Caps themselves are set via the admin API, not here.
# admin:
#   write_keys:
#     - { id: terraform, key: "${GATEWAY_ADMIN_WRITE_KEY_TF}" }
#   read_keys:
#     - { id: reporting, key: "${GATEWAY_ADMIN_READ_KEY}" }
#   admin_groups: [platform-finops]
#   blocked_message: request an increase at https://go.example.com/claude-limits
#   # audit_retention_days: 365
#   # spend_retention_months: 13
#   # identity_retention_days: 90
#   # group_limit_mode: min
#   # pooled_conflict_rule: priority_list
#   # pooled_priority_order: [eng-platform, eng-all]
#   # billing_group_tag: team

# enforcement:
#   fail_closed_on_error: false

# Load test this deployment without calling a model provider. Never on a
# gateway that developers use: every request gets a canned reply.
# load_test_mode:
#   enabled: true
#   # reply_tokens: 750
#   # reply_seconds: 9.5

# Meter at contracted rates instead of USD list price. Requires admin: or a
# managed: policy. With managed:, the same rates also go to signed-in clients.
# Rates below are placeholders, not real contract prices.
# pricing:
#   multiplier: 0.85
#   overrides:
#     - { upstream: anthropic, model: claude-sonnet-4-6, input: 3.30, output: 16.50, cache_read: 0.33, cache_write: 4.125 }

upstreams:
  - provider: anthropic
    auth:
      api_key: ${ANTHROPIC_API_KEY}

  # - provider: bedrock
  #   region: us-east-1
  #   auth: {}

  # - provider: mantle
  #   region: us-east-1
  #   models: [claude-opus-4-8, claude-opus-4-7, claude-haiku-4-5]
  #   auth: {}

  # - provider: anthropicAws
  #   region: us-east-1
  #   workspace_id: wrkspc_...
  #   auth:
  #     api_key: ${ANTHROPIC_AWS_API_KEY}

  # - provider: vertex
  #   region: us-east5
  #   project_id: example-prod
  #   auth: {}

  # - provider: foundry
  #   resource: example-foundry
  #   auth: { use_azure_ad: true }

auto_include_builtin_models: true
models:
  - id: claude-opus-4-8
    label: Claude Opus 4.8
    upstream_model:
      anthropic: claude-opus-4-8
      # bedrock: us.anthropic.claude-opus-4-8
      # mantle: anthropic.claude-opus-4-8
      # anthropicAws: claude-opus-4-8
      # vertex: claude-opus-4-8
      # foundry: <your-opus-deployment-name>
  - id: claude-sonnet-4-6
    label: Claude Sonnet 4.6
    upstream_model:
      anthropic: claude-sonnet-4-6
  - id: claude-haiku-4-5
    label: Claude Haiku 4.5
    upstream_model:
      anthropic: claude-haiku-4-5

managed:
  policies:
    - match: { groups: [contractors] }
      cli:
        availableModels: [claude-haiku-4-5]
        # allow auto-approves these tools; it does not block the rest.
        # Add deny rules to restrict tools.
        permissions: { allow: [Read, Grep] }
    - match: {}
      cli:
        availableModels: [claude-opus-4-8, claude-sonnet-4-6, claude-haiku-4-5]
        # Constrain the Default picker option to each policy's availableModels
        # instead of the built-in default, so no role gets a 400 on Default.
        # The contractors policy inherits this key.
        enforceAvailableModels: true
        permissions:
          allow: [Read, Grep, Edit]
          deny: ["WebFetch"]
        env: { HTTP_PROXY: http://proxy.example.com:8080 }

telemetry:
  forward_to:
    - url: https://otel.internal.example.com:4318
      headers:
        Authorization: Bearer ${OTEL_TOKEN}
```

## Client-side managed settings

Point each developer machine at the gateway through Claude Code's [managed settings](/docs/en/managed-settings). The gateway can't push the login keys itself, because they're what tell the client where the gateway is.

For the CLI, deploy a `managed-settings.json` file to each device, typically via your MDM platform. For the file path, see [where each mechanism stores the policy](/docs/en/managed-settings#where-each-mechanism-stores-the-policy).

In this example file, the two login keys route each developer's `/login` to your gateway:

```json theme={null}
{
  "forceLoginMethod": "gateway",
  "forceLoginGatewayUrl": "https://claude-gateway.internal.example.com",
  "parentSettingsBehavior": "merge"
}
```

`parentSettingsBehavior: "merge"` keeps Claude Desktop's delivery of the egress allowlist to its embedded Claude Code sessions working; [Deliver policy to Claude Desktop sessions](/docs/en/claude-apps-gateway#deliver-policy-to-claude-desktop-sessions) explains the mechanism and where the opt-in must sit.

To refuse Claude Code sessions that aren't on the gateway that `forceLoginGatewayUrl` names, add [`"allowedProviders": ["gateway"]`](/docs/en/settings-reference#allowedproviders) beside the login keys. Requires Claude Code v2.1.285 or later. Leave the `allowedProviders` key off the gateway host, where `claude gateway` refuses to run with it.

> [!NOTE]
>
> If you deliver settings through Group Policy on Windows or a configuration profile on macOS, Claude Code ignores [most keys](/docs/en/managed-settings#how-claude-code-combines-managed-sources) in the `managed-settings.json` file by default. Put all of the file's keys in that policy or profile too. Keep deploying the file: on Windows, Claude Code can use it when it can't read the registry.

### Connect Claude Desktop to a Claude apps gateway

For Claude Desktop, set the `bootstrapUrl` key in Claude Desktop's own [managed configuration](https://claude.com/docs/third-party/claude-desktop/configuration) to `<listen.public_url>/user/bootstrap`. On the gateway, opt users in with a `desktop` key in their policy, as [Claude Desktop overlay](#claude-desktop-overlay) describes.

If you set the `allowedProviders` key in `managed-settings.json`, Claude Desktop's Cowork and Code tab sessions must also match the list:

* **Claude Desktop signed in through your gateway**: for users whose gateway policy delivers settings under the [`code`](#choose-cli-or-code) key, Cowork and Code tab sessions already count as `"gateway"`. For other users, also add [`"customEndpoint"`](/docs/en/settings-reference#allowedproviders) and pin the gateway's URL as `ANTHROPIC_BASE_URL` in the `env` block of `managed-settings.json`.
* **Claude Desktop signed in to claude.ai**: to keep Cowork working, add [`"anthropic"`](/docs/en/settings-reference#allowedproviders) to the list, which also allows Claude Code sessions that connect directly to Anthropic.

### Set gateway sign-in keys in a managed source

Claude Code honors [`forceLoginGatewayUrl`](/docs/en/settings-reference#forcelogingatewayurl), [`gatewayInternalNetworks`](/docs/en/settings-reference#gatewayinternalnetworks), and the `"gateway"` value of [`forceLoginMethod`](/docs/en/settings-reference#forceloginmethod) from a managed source on the machine: `managed-settings.json`, the macOS plist or Windows HKLM registry, or a policy helper. For a developer's own `~/.claude/settings.json`, see [Set the gateway URL in user settings](/docs/en/claude-apps-gateway#set-the-gateway-url-in-user-settings).

Leave `forceLoginMethod` and `forceLoginOrgUUID` out of the settings your [gateway policies](#managed) deliver. If you include either key, Claude Code [can exit at startup](/docs/en/errors#administrator-policy-requires-a-cloud-gateway-sign-in) on machines that have an API key, auth token, or `apiKeyHelper`, even after developers sign in.

## Related

* [Claude apps gateway overview](/docs/en/claude-apps-gateway): quickstart and developer connection
* [Deployment guide](/docs/en/claude-apps-gateway-deploy): IdP setup, container image, Kubernetes and Cloud Run, and operations
* [Spend limits](/docs/en/claude-apps-gateway-spend-limits): per-developer caps and the Admin API