# Claude apps gateway deployment and operations
Source: https://code.claude.com/docs/en/claude-apps-gateway-deploy

Register the gateway with your IdP, build the container, deploy on Kubernetes or Cloud Run, and operate it: health checks, secret rotation, upgrades, and security.

> [!NOTE]
>
> **Plan your gateway's network first.** At sign-in, Claude Code refuses a Claude apps gateway whose hostname resolves to a public IP address, even one the internet can't reach.
>
> A Claude apps gateway can push settings to users' machines, including hooks that run shell commands. The check helps keep users from accidentally signing in to a malicious gateway on the public internet. Keep your own gateway off the internet too.
>
> Choose the gateway's address before you choose where it runs. Usually that's a private address that users reach on your internal network or over a VPN. If your internal network uses public IPv4 ranges, you can list one range that holds both the gateway and your users' machines. Claude Code takes that match as a sign that the gateway is on your internal network. See [Choose an address for the gateway](#choose-an-address-for-the-gateway). If neither fits your network, contact your Anthropic account team.

This page covers the operational side of running [Claude apps gateway](/docs/en/claude-apps-gateway): registering an OAuth client in your identity provider (IdP), deploying the gateway as a container, and running it day-to-day. For every option in the `gateway.yaml` file the gateway reads at boot, see the [Configuration reference](/docs/en/claude-apps-gateway-config).

## Identity provider setup

Register a confidential OAuth/OpenID Connect (OIDC) web application with a single redirect URI, `https://<gateway>/oauth/callback`, and assign it to the users or groups who should have gateway access. The gateway authenticates to the IdP with the registration's client secret, or with a certificate you upload to the registration if your IdP uses [certificate credentials](/docs/en/claude-apps-gateway-config#certificate-client-authentication) instead.

Any OIDC-compliant IdP works: Okta, Microsoft Entra ID, Google Workspace, Keycloak, Dex, PingFederate, and others. The IdP must meet three requirements:

* Serves `/.well-known/openid-configuration`, over HTTPS in production. A loopback [issuer](/docs/en/claude-apps-gateway-config#oidc) requires `CLAUDE_GATEWAY_ALLOW_LOOPBACK=1`.
* Supports the authorization-code flow. If your IdP rejects Proof Key for Code Exchange (PKCE), set `oidc.use_pkce: false`.
* Returns `email` and optionally `groups` in the id_token, or serves them from the userinfo endpoint with `oidc.userinfo_fallback: true`

For private PKI, set `oidc.ca_cert_pem`.

### Configure Okta

If `oidc.issuer` is the Okta org authorization server, such as `https://example.okta.com`, make these changes to get email and group claims:

* Set `oidc.userinfo_fallback: true`, because the id_token can omit `email` and `groups`
* For groups, set `oidc.scopes: [openid, profile, email, offline_access, groups]` and allow your groups in the app's groups claim filter

With a custom authorization server, such as `https://example.okta.com/oauth2/default`, configure it to return `email` and optionally `groups` in the id_token.

### Configure Microsoft Entra ID

To sign developers in with Microsoft Entra ID, set `oidc.issuer` to `https://login.microsoftonline.com/<tenant-id>/v2.0`. To match developers by group, have Entra send groups or App Roles:

* **Groups**: [add a groups claim](https://learn.microsoft.com/en-us/entra/identity-platform/optional-claims#configure-groups-optional-claims) to the app registration. If Entra emits group Object IDs, as it does by default, use those IDs in `managed.policies.match.groups`.
* **App Roles**: for human-readable names, [define and assign App Roles](https://learn.microsoft.com/en-us/entra/identity-platform/howto-add-app-roles-in-apps) and set `oidc.groups_claim: roles`

### Configure Google Workspace

To sign developers in with Google Workspace, set `oidc.issuer` to `https://accounts.google.com`. To get groups and refresh tokens from Google, set these keys:

* **Groups**: Google's id_token doesn't carry groups, so configure [`oidc.google_groups`](/docs/en/claude-apps-gateway-config#oidc) to use group-based `allowed_groups` or `managed.policies`. Without it, use `oidc.allowed_email_domains` for membership gating and `managed.policies.match.email_domain` for policy assignment.
* **Refresh tokens**: Google ignores the `offline_access` scope, so set `oidc.scopes: [openid, profile, email]` and `oidc.extra_auth_params: { access_type: offline, prompt: consent }`

### Renew sessions with refresh tokens

Refresh tokens let the gateway renew a developer's session silently. When the IdP disables a user and refuses the next refresh, the session ends within [`ttl_hours`](/docs/en/claude-apps-gateway-config#session).

The gateway requests `offline_access` by default to get a refresh token. If your IdP requires explicit consent for offline access, configure the OAuth client to allow it.

> [!WARNING]
>
> If your IdP can't issue refresh tokens, developers re-run the browser login when their session expires. To keep that from happening every hour, raise [`session.ttl_hours`](/docs/en/claude-apps-gateway-config#session) to `8` or `12`. A disabled user then keeps access until the longer TTL elapses.

## Deployment

The gateway is a single stateless Linux binary that coordinates through Postgres, so deploy it the way you deploy any other stateless service in your environment. Keep it inside your network, where your developers can reach it over HTTPS and it can reach your IdP, and treat it like any service holding a production credential.

A few decisions shape the deployment beyond where it runs:

* **Cost**: no separate license or per-seat fee. The gateway is part of the `claude` binary, so you pay for inference through your existing commitment, plus the compute it runs on.
* **Bypass**: the gateway doesn't enforce that the only route to a model goes through it. A developer with their own credential can still call the provider directly, so closing that path is a network policy decision, for example blocking egress to `api.anthropic.com` except from the gateway. Blocking that egress also breaks the [WebFetch domain safety check](/docs/en/data-usage#webfetch-domain-safety-check), which calls `api.anthropic.com` from each developer's machine. Set `skipWebFetchPreflight: true` in the managed policy to disable it.
* **Multiple gateways**: each is a separate deployment with its own config. A developer who switches gateways signs in again, since Claude Code keeps one gateway sign-in per `CLAUDE_CONFIG_DIR` directory. To serve multiple OIDC issuers, run separate instances.
* **Serverless**: Cloud Run works if you set `min-instances: 1` to avoid cold OIDC discovery. Lambda and Cloud Functions don't work, because the gateway is a long-running HTTP server.

### Configure your load balancer or ingress

If you put a load balancer or ingress in front of the gateway, check these settings:

* **Client addresses**: if the load balancer appends each client's address to `X-Forwarded-For`, list its source ranges in [`listen.trusted_proxies`](/docs/en/claude-apps-gateway-config#listen). Until you do, developers share one per-IP [sign-in limit](#large-rollouts), and the gateway uses the load balancer's IP for your [`access_control`](/docs/en/claude-apps-gateway-config#http-tuning) lists and audit events. The [Google Cloud](/docs/en/claude-apps-gateway-on-gcp) and [AWS](/docs/en/claude-apps-gateway-on-aws) examples show values.
* **Redirects**: don't redirect requests bound for the gateway's device-authorization and token endpoints, for example with an HTTP-to-HTTPS or host-canonicalization rewrite at the ingress. Claude Code doesn't follow redirects on those requests, so an ingress rule that redirects them breaks sign-in and token refresh.
* **Idle timeout**: set the load balancer's idle timeout longer than the gateway's keepalive interval. A default such as the ALB's 60 seconds is enough to keep a quiet stream open.

On every upstream except `provider: anthropic`, the gateway writes an SSE `ping` once a stream has been silent for about 15 seconds. Gateways older than v2.1.229 send nothing during quiet periods on those upstreams, so update them or [raise the timeout](/docs/en/claude-apps-gateway-on-aws#troubleshooting). On `provider: anthropic`, the gateway passes through the Anthropic API's own pings.

### Choose an address for the gateway

Claude Code accepts a gateway's address in one of two ways:

* **Private address**: put the gateway behind an internal load balancer or VPN, with a hostname that resolves only to private addresses, such as RFC 1918 or CGNAT `100.64.0.0/10`. Users' machines can be on any address. The [private-network prerequisite](/docs/en/claude-apps-gateway#prerequisites) lists the accepted ranges.
* **Declared block**: if your internal network uses public IPv4 space your organization owns, list the block in the `gatewayInternalNetworks` managed setting. The gateway and the user's machine must both be in that block. See [Allow a gateway on public address space you own](/docs/en/claude-apps-gateway#allow-a-gateway-on-public-address-space-you-own).

If no single block contains both, give the gateway a private address instead.

### Container image

Build your own image around the native `claude` binary from the standard Claude Code release:

1. Download the Linux build for your image architecture from a pinned release: `https://downloads.claude.ai/claude-code-releases/<version>/<build>/claude`. `<version>` is a release number from the [changelog](/docs/en/changelog), such as `2.1.309`. `<build>` is `linux-x64` or `linux-arm64`, with `-musl` appended for a musl-based image.
2. Verify it against the release's GPG-signed `manifest.json` as described in [Binary integrity and code signing](/docs/en/setup#binary-integrity-and-code-signing).
3. Run `chmod +x claude`, then copy it into the build context.

Mirror the release into your internal registry if your builds can't reach the release host, and pin the version your fleet runs.

Beyond the binary, the image needs:

* **A C library**: glibc, or musl for a `-musl` build. The binary has no other dynamic dependencies.
* **A writable state directory**: the gateway runs as any user, but minimal images have no writable home. Set `CLAUDE_CONFIG_DIR` to a writable path such as `/tmp/.claude`.
* **The container command**: `claude gateway --config /etc/claude/gateway.yaml`, with the config file mounted read-only and secrets supplied as environment variables. The gateway listens on `listen.port`, default `8080`.

### Kubernetes

Run the gateway as a Deployment, like any stateless service:

* Mount the config from a ConfigMap and secrets from a Secret; reference secrets in the YAML via `${file:/path/to/secret}` or as environment variables
* Terminate TLS at the Ingress and set `listen.public_url` to the Ingress hostname
* Point the readiness probe at `GET /readyz` and the liveness probe at `GET /healthz`

For a worked example on AWS, covering ECS Fargate or EKS, Amazon RDS, and AWS Secrets Manager, see [Deploy on AWS](/docs/en/claude-apps-gateway-on-aws).

Prefer the platform's workload identity over static keys; the [`upstreams` reference](/docs/en/claude-apps-gateway-config#upstreams) has per-platform setup details.

### Cloud Run

To run the gateway on Cloud Run, configure the service as follows:

* Leave `listen.port` at its default of `8080`, which matches Cloud Run's default `PORT`, or set `port: ${PORT}`
* Set `public_url` to the `https://` origin of an internal load balancer, because `/login` [rejects public addresses](/docs/en/claude-apps-gateway#prerequisites) and the `*.run.app` URL resolves to one. You can use the Cloud Run URL if `*.run.app` resolves privately on your network, through Private Service Connect and a Cloud DNS private zone.
* Mount the config as a secret volume
* Set `min-instances: 1` to avoid a cold OIDC discovery on first request

For a complete worked example on Google Cloud, covering Cloud Run or GKE, Cloud SQL, and Secret Manager, see [Deploy on Google Cloud](/docs/en/claude-apps-gateway-on-gcp).

### Push the gateway URL to developer machines

Once the gateway is serving, push `forceLoginMethod`, `forceLoginGatewayUrl`, and `parentSettingsBehavior: "merge"` to each developer's machine through managed settings, via MDM or by writing the per-OS `managed-settings.json` directly.

Once you deploy these settings, Claude Code stops accepting a leftover API key or claude.ai login as a sign-in, so plan the push together with your sign-in instructions. [Administrator policy requires a Cloud gateway sign-in](/docs/en/errors#administrator-policy-requires-a-cloud-gateway-sign-in) describes the messages developers see.

See [where each mechanism stores the policy](/docs/en/managed-settings#where-each-mechanism-stores-the-policy) for the file paths, and [Client-side managed settings](/docs/en/claude-apps-gateway-config#client-side-managed-settings) for the Claude Desktop `bootstrapUrl` equivalent.

### Large rollouts

Sign-in is rate limited per client IP address, and the defaults suit a small team. Each address gets 30 sign-in starts and 10 code submissions every 10 minutes.

A rollout to thousands of developers can reach those limits on the first morning, for one of two reasons:

* **The gateway can't see past your load balancer**: without [`listen.trusted_proxies`](/docs/en/claude-apps-gateway-config#listen), every developer appears to come from the load balancer's address and shares one limit
* **Many developers share a few NAT or VPN egress addresses**: they share those addresses' limits

If the load balancer [belongs in `listen.trusted_proxies`](/docs/en/claude-apps-gateway-config#listen), list it before you change anything else. If developers still share addresses, raise [`rate_limits`](/docs/en/claude-apps-gateway-config#http-tuning).

To size the `max` value of each limit, divide the developers by the egress addresses they share. Estimate how many of the developers on one address sign in within one `window_seconds` period, which is 10 minutes by default. Then double that number to cover retries and developers who sign in to both Claude Code and Claude Desktop.

For example, 10,000 developers behind 4 egress addresses sign in evenly over an hour. That is 2,500 developers per address and about 420 of them in each 10 minutes, which you double and round up to 1,000. The example below sets both limits to 1,000:

```yaml theme={null}
rate_limits:
  device_authorization: { max: 1000, window_seconds: 600 }
  device_verify: { max: 1000, window_seconds: 600 }
```

`device_verify` is what stops someone from guessing another developer's sign-in code, so raise it only as far as your estimate needs. Even at these limits, a code is 8 characters from a 20-character alphabet and expires after 10 minutes, so guessing stays impractical; see [User-code brute-force resistance](#user-code-brute-force-resistance).

When your IdP issues refresh tokens, Claude Code renews sessions silently, so you can lower both limits again after the rollout. Without refresh tokens, developers sign in again every [`session.ttl_hours`](/docs/en/claude-apps-gateway-config#session). Leave both limits raised, and size them to also cover those repeat sign-ins.

From v2.1.274, these messages appear when developers reach a sign-in limit:

* **Claude Code** shows `The gateway is limiting sign-in attempts right now` for the `rate_limits.device_authorization` limit.
* **The gateway's verification page** shows `Too many attempts came from your network` for the `rate_limits.device_verify` limit.
* **The gateway** logs a `sign-in refused` line for either limit, naming the setting to change.

## Operations

Once the gateway is serving traffic, day-to-day operation is reading its logs, probing its health, and rotating its secrets on your schedule.

### Logs

A Claude apps gateway writes two streams to stderr:

* **Audit events**: single-line JSON per security-relevant event. Pipe stderr to your log aggregator.

  The events emitted include `config.load`, `session.mint`, `session.refresh`, `device.authorize`, `device.verify`, `device.callback`, `device.token`, `auth.denied`, `access.denied`, `access.public_client`, `inference`, `managed.serve`, `desktop_bootstrap.serve`, `desktop_bootstrap.denied`, `spend.blocked`, `admin.denied`, `admin.limit.upsert`, and `admin.limit.delete`. Fields vary by event:

  * Successful mint and refresh events carry `sub`, `email`, `client_ip`, and the result
  * `auth.denied` and `access.denied` carry the reason and client IP, plus the request path for `auth.denied`, since no user identity exists at those denials. Two `access.denied` reasons change what the event carries:
    * `xff_unparseable`: the event also carries the `X-Forwarded-For` entry that couldn't be read
    * `client_ip_unknown`: the event carries no client IP, because the connection had no peer address while an `access_control` list was set
  * `access.public_client` carries the client IP of the first request per process to arrive from a public address while `access_control.allow_cidrs` is empty. The gateway serves the request as usual; the event signals that the gateway may be reachable from the public internet. See the [`access_control` reference](/docs/en/claude-apps-gateway-config#http-tuning) for what counts as public and for the recommended allow list.
  * `inference` records which upstream served the request, the response status, and any `upstream_request_id` or `upstream_cloud_request_id` to quote to the upstream's support. The gateway server needs Claude Code v2.1.295 or later for `upstream_request_id` and v2.1.311 or later for `upstream_cloud_request_id`.
  * `desktop_bootstrap.denied` records a rejected Claude Desktop bootstrap fetch with the reason (`not_configured`, `policy_not_opted_in`, or `no_policy_matched`) and the user's identity
  * `spend.metered` records a request's tokens and estimated cost when you [log spend by group](/docs/en/claude-apps-gateway-spend-limits#log-spend-by-group) with `admin.billing_group_tag`
  * `guardrail.trace` records [which filter fired](/docs/en/claude-apps-gateway-config#log-which-guardrail-filter-fired), without the matched text
  * `admin.denied` records a rejected admin-API auth attempt with the client IP, method, path, and one of these reasons, without the presented key material:
    * `invalid_key`: the `x-api-key` header matched no configured key
    * `bearer_rejected`: the request had only an `Authorization` header, and it didn't verify as a gateway session in `admin.admin_groups`
    * `no_credentials`: both headers were missing
* **Operational logs**: human-readable `[gateway]`-prefixed lines for boot, warnings, and upstream errors

#### Set the operational log level

To change how much the operational log records, set the `CLAUDE_GATEWAY_LOG_LEVEL` environment variable to `debug`, `info`, `warn`, or `error`. The default is `info`. The gateway emits audit events at every level.

At `debug`, each sign-in and refresh also logs the names, not the values, of the claims in the id_token, plus the names of the userinfo claims when `userinfo_fallback` supplied any, so you can diagnose `email_claim` and `groups_claim` settings without logging PII.

#### Spot other programs using a developer's gateway token

To look for a program other than Claude Code that's using a developer's gateway token, check the `user_agent` field in that developer's `inference` audit events. Claude Code and Claude Desktop send a value that starts with `claude-cli/` or contains `Claude/`, so any other value points to another program. Requires Claude Code v2.1.340 or later on the gateway server.

A program can send the same value as Claude Code, and [the gateway can't verify which program is signing in](/docs/en/claude-apps-gateway#other-gateway-implementations). In the same `inference` events, these fields can also point to another program:

* `client_ip`: look for an address that's unusual for the developer.
* `request_id_from_client`: look for `true`, because the gateway generates the request ID for requests from Claude Code and Claude Desktop.

To reject most other programs, turn on the [`require_loaded_settings`](/docs/en/claude-apps-gateway-config#reject-most-programs-other-than-claude-code) setting.

#### Write operational logs as JSON

If your log collector reads each line's level from a JSON field, set `CLAUDE_GATEWAY_LOG_FORMAT=json` in the gateway's environment. Requires Claude Code v2.1.319 or later on the gateway server.

Each operational log line is then one object with `severity`, `time`, and `message`:

```json theme={null}
{"severity":"INFO","time":"2026-11-04T17:03:21.512Z","message":"claude gateway listening on http://0.0.0.0:8080"}
```

`severity` is the log level in capitals, with `warn` written as `WARNING`.

On every start, the gateway also writes one `WARNING` line reminding you to keep it off the public internet, whatever your network setup. To hide it, set `CLAUDE_GATEWAY_LOG_LEVEL=error` in the gateway's environment; your collector then gets only the operational log's `ERROR` lines.

Audit events, which also go to stderr, don't change. They carry `ts` and `evt`, and no `severity`.

### Health

To monitor each replica, use `GET /healthz` as a liveness probe and `GET /readyz` as a readiness probe. `/readyz` verifies the store is reachable. If you set a [readiness grace period](#readiness-grace-period), `/readyz` keeps reporting ready for up to that long after the store stops answering.

Both endpoints are exempt from `access_control.allow_cidrs`, so probes keep working on a locked-down listener.

### Concurrent upstream requests

By default, each gateway replica sends at most 256 requests upstream at the same time. A streaming response counts against the limit until the stream ends.

A request that arrives while a replica is at the limit waits inside the gateway for a free slot. The developer sees a response that is slow to start or appears to hang. On a `provider: anthropic` upstream, a request that waits longer than [`timeouts.upstream_ttfb_ms`](/docs/en/claude-apps-gateway-config#http-tuning) gives up on that upstream, and fails with a 502 when no later upstream serves it.

The startup log line that contains `upstream requests:` shows the limit in effect. While a replica has more requests open than the limit, it also logs a warning that contains `client requests are open`, at most once a minute.

To serve more requests at once, you have two options:

* Add replicas.
* Raise the limit on each replica. Set the `BUN_CONFIG_MAX_HTTP_REQUESTS` environment variable on the gateway container to a whole number from 1 to 65535, then restart the container.

A replica fills its limit at a request rate of about the limit divided by the average number of seconds a request stays open. For example, if requests stay open for 10 seconds on average, a replica at the default limit of 256 fills it at about 26 requests a second.

If you autoscale on CPU, a replica at the limit queues requests without triggering a scale-out, so set the target below the CPU level your replicas show when they log the `client requests are open` warning.

> [!WARNING]
>
> Every open request holds memory in the gateway process while it streams and while it waits for a slot. If you keep the limit at 256, memory on an overloaded replica still grows, because waiting requests keep their request bodies. Size the container's memory for the number of requests open at peak, and watch memory when you change the limit. A replica that runs out of memory is killed and drops every stream it holds.

In a load test with [`load_test_mode`](/docs/en/claude-apps-gateway-config#load_test_mode), requests don't wait at this limit, but a replica still logs the `client requests are open` warning.

### Keep `API_TIMEOUT_MS` above the gateway's time to first byte

If you lower [`API_TIMEOUT_MS`](/docs/en/network-config#streaming-idle-watchdogs) to retry an unanswered request sooner, keep it above the time the gateway takes to send the first bytes of a streaming response. A request that waits longer times out, and so does each retry that waits as long, so the turn can end with `Request timed out`.

Set the value for the upstream you use:

* **`provider: anthropic`**: set `API_TIMEOUT_MS` above the longest time your upstream takes to send its first event.
* **Every other upstream**: set it more than 20 seconds above the longest time your upstream takes to return response headers. For a gateway older than v2.1.229, use the `provider: anthropic` rule.

On top of that time, allow for any [wait for a free slot](#concurrent-upstream-requests) and for the wait on a down upstream before [failover](/docs/en/claude-apps-gateway-config#multiple-upstreams). Keep the value above the longest [non-streaming request](/docs/en/network-config#streaming-idle-watchdogs) too.

### Retry an unanswered request sooner with the first-byte deadline

To make Claude Code retry an unanswered streaming request sooner, give it a first-byte deadline by setting [`CLAUDE_STREAM_FIRST_BYTE_TIMEOUT_MS`](/docs/en/env-vars) on your developers' machines. The deadline limits how long the first attempt waits for response headers. Without it, that attempt can wait 5 to 6 minutes by default. Requires Claude Code v2.1.307 or later on the developer's machine.

Set the variable to a positive whole number of milliseconds, in a [gateway policy's `env` block](#deliver-the-value-in-a-policy) or a developer's shell. Keep the value above your gateway's longest [time to first byte](#keep-api_timeout_ms-above-the-gateways-time-to-first-byte), or Claude Code can abort and re-send healthy requests whose headers take longer. This example sets 60 seconds in a developer's shell:

```bash theme={null}
export CLAUDE_STREAM_FIRST_BYTE_TIMEOUT_MS=60000
```

Keep `API_TIMEOUT_MS` well above the [body idle timeout](/docs/en/network-config#streaming-idle-watchdogs), or one unanswered re-send can end the turn with [No response from API](/docs/en/errors#no-response-from-api).

To confirm the deadline fired, have a developer start Claude Code with [debug logging](/docs/en/network-config#verify-your-configuration), then search the log for `[first-byte] no response headers`.

### Outage behavior

If Postgres goes down, the gateway itself keeps serving signed-in developers and new sign-ins fail. Whether developers actually keep working depends on how your orchestrator handles readiness:

* **Existing sessions**: bearer tokens validate locally with the JWT secret, session refreshes don't touch the store, and the gateway process can still serve inference
* **New sign-ins**: fail until Postgres recovers, because the device flow and its rate-limit counters live in Postgres
* **[Spend-limit enforcement](/docs/en/claude-apps-gateway-spend-limits#postgres-availability)**: fails open by default during the outage, so inference still flows; flip it to fail closed if you'd rather block than run unmetered
* **Readiness**: by default `/readyz` reports not-ready as soon as Postgres is unreachable, so every replica fails its readiness check at once. Where traffic only reaches replicas that pass the check, all traffic, including inference the gateway could still serve, fails until Postgres recovers. The liveness probe on `/healthz` keeps passing throughout.

If your IdP goes down, existing sessions work until `ttl_hours` and new logins fail. A session refresh gets a try-again answer and succeeds once the IdP is back. Set a longer `ttl_hours` if your IdP has frequent maintenance windows.

#### Readiness grace period

To keep signed-in developers working through a short Postgres outage such as a database failover, set [`store.readiness_grace_seconds`](/docs/en/claude-apps-gateway-config#store) to longer than the failover takes, for example `300`. With spend limits on and the default fail-open behavior, requests through a replica that stays ready are unmetered until Postgres recovers, so keep the value as low as covers your failover. If you set [`enforcement.fail_closed_on_error: true`](/docs/en/claude-apps-gateway-config#enforcement), the gateway refuses signed-in developers' inference with the `429` `spend limit unavailable` message until Postgres recovers, even while replicas still pass their readiness check.

The setting requires Claude Code v2.1.282 or later on the gateway server. An earlier gateway refuses to start when it finds the key, so upgrade every replica before you add it. [Upgrades](#upgrades) covers rolling back.

If you point the readiness probe at `/healthz` instead, replicas also keep passing it through an outage, but `/healthz` never reports not-ready, so a replica whose Postgres connection doesn't recover keeps passing too.

### JWT secret rotation

Rotate the signing secret in stages so existing sessions stay valid:

1. Generate a new secret. Set the `session.jwt_secret` field to an array with the old secret first and the new secret last, then roll the deployment.
2. After every replica has restarted, move the new secret to the front of the array and roll again. New tokens sign with the new secret; old tokens still verify.
3. After every replica has restarted a second time, wait the `ttl_hours` lifetime plus a margin. Then remove the old secret and roll again.

To make everyone sign in again at once, revoke refresh tokens in your IdP, then replace the whole `session.jwt_secret` value with a new secret and roll the deployment.

To offboard one developer, disable them in your IdP and revoke their refresh token. If the IdP refuses their next refresh, their session ends within the `ttl_hours` lifetime.

### Postgres

The gateway stores its state in a PostgreSQL database:

* **Database**: PostgreSQL itself, self-hosted or managed, at the [minimum version](/docs/en/claude-apps-gateway#prerequisites) or later. Databases that only implement the Postgres protocol, such as distributed SQL databases, aren't supported.
* **Address**: `store.postgres_url` takes one host. If the database has several nodes, use the address in front of them, such as your managed service's endpoint, a load balancer, or a virtual IP. Set a [readiness grace period](#readiness-grace-period) longer than a failover takes.
* **TLS**: set `sslmode=verify-full` in the `store.postgres_url` value, with a host name that's in the database's certificate. Add the database's CA certificate to the file that [`NODE_EXTRA_CA_CERTS`](/docs/en/network-config#custom-ca-certificates) points to. The [Google Cloud guide](/docs/en/claude-apps-gateway-on-gcp) uses `sslmode=require`, which encrypts the connection without verifying the certificate.
* **Role**: the gateway applies its own schema migrations at boot and on every upgrade, so its database role needs rights to create and alter tables. Point it at a database or schema dedicated to the gateway to keep that grant narrow.

The gateway keeps these data tables plus a `_migrations` table, all created by its boot-time migrations:

| Table | Contents | Retention |
| - | - | - |
| `kv` | Device grants (10-minute TTL) and rate-limit counters | TTL per row |
| `spend` | Per-principal period-to-date spend counters, in cents | `admin.spend_retention_months`, default 13 |
| `spend_limits` | Configured spend caps and pooled budgets | Until deleted via the API |
| `admin_audit` | Admin API mutation trail | `admin.audit_retention_days`, default 365 |
| `principal_emails` | Each principal's last-seen email, display name, and IdP groups. Contains PII. | `admin.identity_retention_days` since last activity, default 90 |
| `principal_groups` | From gateway v2.1.317, the IdP groups in each principal's tokens, by UTC day. Contains PII. | `admin.identity_retention_days` from the row's day, default 90 |
| `pooled_spend` | From gateway v2.1.316, each group's monthly spend against its pooled budget, in cents. | `admin.spend_retention_months`, default 13 |

A 30-second loop expires `kv` rows past their TTL, and an hourly sweep enforces the retention windows on the spend tables.

If you use spend limits, back up the database regularly, because you lose spend tracking and caps if you lose the database.

#### Size the connection pool

Each replica opens up to [`store.max_connections`](/docs/en/claude-apps-gateway-config#store) Postgres connections, five by default. Keep replicas × `store.max_connections` at or below the connections the database has left for the gateway:

* **Replicas**: count the most that run at once. Start from your autoscaling maximum, or your replica count if you don't autoscale, and add the extra replicas a rolling update starts before it stops old ones. On Amazon ECS with default settings, and on Cloud Run, that can be as many again.
* **Connections left**: take the database's `max_connections`, then subtract what the database reserves and what other clients hold. PostgreSQL reserves `superuser_reserved_connections`, three by default. A managed service can reserve more, so check its documentation.

For example, take an autoscaling maximum of six, rolling updates that start at most two extra replicas, and the default pool of five. That needs (6 + 2) × 5 = 40 connections. A database with a `max_connections` of 50 and two connections held by other clients has 50 − 3 − 2 = 45 left, so the total fits.

If your total doesn't fit, change one of these:

* **The database**: raise its `max_connections`
* **The replicas**: run fewer, or have your orchestrator start fewer extra replicas in a rolling update
* **The pool**: lower `store.max_connections`, but with [spend limits](/docs/en/claude-apps-gateway-spend-limits) on, keep it large enough for each replica's load. Otherwise spend checks can [time out](/docs/en/claude-apps-gateway-spend-limits#postgres-availability) waiting for a connection, and the gateway logs `spend check failed: spend precheck timed out`.

### Let open requests finish when a replica stops

When your orchestrator stops a replica with `SIGTERM`, as in a rolling restart or a scale-in, the gateway stops accepting new connections. It lets requests and streams already in flight finish within a drain window, 25 seconds by default. Draining requires gateway v2.1.274 or later.

If requests are still open when the drain window ends, the gateway closes them and logs a warning that contains `drain window over after`.

To give long streams more time on Kubernetes and Amazon ECS, raise both of these together:

* **The drain window**: set the `CLAUDE_GATEWAY_DRAIN_TIMEOUT_MS` environment variable on the gateway container to a positive whole number of milliseconds, such as `110000`
* **Your orchestrator's grace period**: `terminationGracePeriodSeconds` on Kubernetes, or `stopTimeout` on Amazon ECS

The grace period defaults to 30 seconds on both platforms. Keep it at least 5 seconds longer than the drain window, or the orchestrator kills the gateway before the drain finishes. On Kubernetes, add the duration of any `preStop` hook as well, because the grace period starts counting before the hook runs.

Your platform may also cap how long the drain can run:

* **Amazon ECS on Fargate**: `stopTimeout` allows at most 120 seconds
* **Cloud Run**: stops an instance 10 seconds after `SIGTERM`, so open streams get at most 10 seconds there, whatever the drain window is

### Upgrades

Replicas are stateless, so a [rolling restart](#let-open-requests-finish-when-a-replica-stops) loses no gateway state. The new binary migrates the database schema at boot. When you roll back, a prior binary ignores migrations it doesn't know.

Before you roll back, remove any config key that a later release added, or the prior binary can fail to boot. If it's a policy's `code` key, [change it back to `cli`](/docs/en/claude-apps-gateway-config#choose-cli-or-code) instead.

> [!WARNING]
>
> Removing only the `groups` key from an upstream leaves it open to every developer. See [what to remove before you roll back](/docs/en/claude-apps-gateway-config#roll-back-a-gateway-that-uses-groups).
>
> After you remove the `admin.billing_group_tag` key and redeploy, wait for [`session.ttl_hours`](/docs/en/claude-apps-gateway-config#session) to pass before you roll back to a version earlier than v2.1.327. Otherwise, requests that still send a group can fail with a `400` until the developer's sign-in renews or they run `/login`.

Because you pin the gateway's version in your own image, fixes in new Claude Code releases, including security fixes, reach your deployment only when you update the pin and redeploy. Include the gateway in the same patching cadence you use for other services that hold production credentials.

## Security

This section answers the questions a security review asks: what data flows through the gateway and where it goes, which attacks the design defends against, and which answers belong in a compliance questionnaire.

### Data flow

This table shows where each kind of data goes:

| Data | Path | Sent to Anthropic by the gateway |
| - | - | - |
| Inference (prompts, completions) | CLI → gateway → your upstream | Depends on your upstreams, as described after this table |
| Telemetry (OTLP metrics, plus [opt-in logs and traces](/docs/en/claude-apps-gateway-config#telemetry)) | CLI → gateway → your collector | Never |
| Identity (email, groups, sub) | IdP → gateway → CLI; the CLI stamps it on OTLP exports. If you turn on [`forward_user_identity`](/docs/en/claude-apps-gateway-config#per-user-identity-headers-for-a-proxy-you-run), the gateway also sends the developer's email and IdP subject as headers to your proxy | Never |
| Managed settings | Your gateway YAML → CLI | Some settings can reach Anthropic when your prompts do, because Claude Code sends them to the model. Examples are permission rules, auto mode settings, and instructions in the [`claudeMd`](/docs/en/settings-reference#claudemd) key |
| Audit log | Gateway stderr → your aggregator | Never |

To see whether model requests, including prompts, reach Anthropic, check which [upstreams](/docs/en/claude-apps-gateway-config#upstreams) you configure.

* Anthropic processes requests sent to the Claude API, Claude Platform on AWS, Claude Models on Google Cloud (Anthropic managed), and Microsoft Foundry.
* On Google Cloud's Agent Platform, [some Claude models](https://support.claude.com/en/articles/18466110-compare-cloud-providers) also require you to turn on sharing prompts and responses with Anthropic.
* On both Agent Platform and Amazon Bedrock, Covered Models, such as Claude Fable and Mythos models, require [at least 30 days of data retention](https://support.claude.com/en/articles/15425695-covered-models) by default.

### Threat model summary

The gateway sits inside your network perimeter, but individual developer laptops aren't treated as trusted. The design accounts for this in three ways:

* Developers hold short-lived JWTs instead of raw upstream keys. The CLI-to-gateway leg uses the RFC 8628 device grant, and the gateway's authorization-code exchange with the IdP runs PKCE in the default configuration, so an intercepted IdP authorization code is useless.
* The device-verification page enforces same-origin POST and a per-IP rate limit per RFC 8628 §5.1. See [User-code brute-force resistance](#user-code-brute-force-resistance).
* The gateway's requests to your IdP, your OTLP collectors, and `provider: anthropic` upstreams go through a [server-side request forgery (SSRF) guard](#ssrf-guard).

Two threats are out of scope because they are your infrastructure to secure:

* **A compromised gateway host**: the host has the upstream credential and distributes [managed settings](/docs/en/claude-apps-gateway-config#managed) to every connected developer, so control over the gateway's configuration is comparable to control over your MDM. The CLI's [approval dialog](/docs/en/server-managed-settings#security-approval-dialogs) for shell-capable settings limits silent changes but doesn't replace host security.
* **A malicious OIDC provider**: the provider signs the id_tokens the gateway trusts, so it can assert any identity.

#### SSRF guard

The SSRF guard covers the gateway's requests to your IdP, your OTLP collectors, and `provider: anthropic` upstreams. It resolves DNS, blocks link-local and cloud-metadata addresses, plus loopback and `0.0.0.0` by default, and pins the connection to the resolved IP. Those requests then can't be redirected to cloud metadata endpoints.

The guard allows RFC 1918 private ranges, because IdPs and OTLP collectors commonly live on private IPs.

The check works differently in these setups:

* **Upstreams other than `provider: anthropic`**: when it loads the config, the gateway refuses a `base_url` that names a blocked address or a metadata hostname. The provider's SDK then connects without the DNS check.
* **[Proxy-only egress](/docs/en/claude-apps-gateway-config#proxy-only-egress)**: the address check moves to your forward proxy. The gateway sends it hostnames, and the proxy's allowlist must refuse the blocked destinations.
* **[Connecting to the IdP by hostname](/docs/en/claude-apps-gateway-config#connect-to-the-idp-by-hostname)**: the address check moves to your forward proxy for the IdP requests it carries. The proxy must refuse the blocked destinations for those too.
* **`CLAUDE_GATEWAY_ALLOW_LOOPBACK=1` in the gateway's environment**: the gateway relaxes the loopback block for every operator-configured URL. It also skips the boot-time warning that checks whether the pod can reach the cloud metadata endpoint.

Allow loopback only when the gateway must reach something there, such as a local-development IdP or a sidecar OTLP collector on `localhost`. Prefer giving the collector its own internal address.

If you add your own egress controls, let the gateway reach the metadata server whenever it uses instance-metadata credentials such as workload identity.

### User-code brute-force resistance

The `user_code` a developer types into the `/device` verification page is 8 characters drawn from a 20-character alphabet, which yields 20⁸ or about 2.56×10¹⁰ combinations, and it expires after 10 minutes.

The gateway applies per-IP rate limits on the device-grant endpoints, configurable via [`rate_limits`](/docs/en/claude-apps-gateway-config#http-tuning). [Large rollouts](#large-rollouts) shows how to size them. The limits apply only to the sign-in flow, not to inference.

### Compliance posture

* **Data residency**: [Data flow](#data-flow) shows where each kind of data goes. When the Anthropic API is a configured upstream, your existing data-handling agreement applies to the inference path.
* **Host-process traffic**: the host process is the Claude Code CLI. `claude gateway` runs under the same third-party rules as Amazon Bedrock and Google Cloud's Agent Platform deployments and doesn't send telemetry to Anthropic. Before v2.1.227, the host process sent:
  * **Startup telemetry**, such as product version and platform. Setting `CLAUDE_CODE_DISABLE_NONESSENTIAL_TRAFFIC=1` in the container environment turned it off.
  * **One `HEAD` request at boot**, with no body or credentials, to `/api/hello` on `https://api.anthropic.com`, or on `ANTHROPIC_BASE_URL` when the environment set it. The host process skipped this request when the environment set a proxy variable such as `HTTPS_PROXY` or an mTLS client certificate. It ignored the response, so blocking the request at the egress firewall didn't affect the gateway.
* **Client analytics**: the CLI disables its own usage analytics and error reporting while signed in to a gateway. Before the first sign-in, the CLI still sends startup events to Anthropic, including on machines whose managed settings force gateway sign-in. To keep those off too, deliver [`DISABLE_TELEMETRY`](/docs/en/managed-settings#turn-telemetry-off-for-your-organization) in the same [client-side managed settings](/docs/en/claude-apps-gateway-config#client-side-managed-settings) that force gateway sign-in.
* **Error reporting**: the CLI turns error reporting off whenever its model requests go to any endpoint other than Anthropic's first-party API, such as Amazon Bedrock or a custom `ANTHROPIC_BASE_URL`.
* **Client machines**: developers' CLIs still send WebFetch hostname checks and version checks to Anthropic unless `CLAUDE_CODE_DISABLE_NONESSENTIAL_TRAFFIC=1` and `skipWebFetchPreflight: true` are set. [Plugin marketplace requests](#plugin-marketplace-requests) have their own off switches. See [data usage](/docs/en/data-usage).
* **Survey ratings**: while signed in to a gateway, the CLI disables the Anthropic-bound rating upload together with the analytics streams, so it doesn't send ratings to Anthropic.
* **Transcript sharing**: choosing Yes on a survey's transcript-share prompt writes a local file under `~/.claude/feedback-bundles/` instead of uploading to Anthropic.
* **Client updates**: update checks are separate from gateway traffic. Pin versions through your own distribution. To block the CLI's updates, set the [`DISABLE_UPDATES`](/docs/en/setup#disable-auto-updates) variable to `1`.
* **TLS**: serve `public_url` over HTTPS in production, either from the gateway's own listener via `listen.tls` or from a TLS-terminating ingress in front of plain-HTTP replicas, with `listen.public_url` set in both cases. The gateway doesn't refuse plain HTTP. The IdP must serve HTTPS in production. For the database connection, see [Postgres](#postgres). Set `Strict-Transport-Security` at your ingress.
* **Vulnerability disclosure**: follow [Reporting security issues](/docs/en/security#reporting-security-issues)

### Plugin marketplace requests

Claude Code fetches plugin marketplaces directly from each developer's machine, not through the gateway. [Network access requirements](/docs/en/network-config#network-access-requirements) lists the hosts.

The first time a developer starts an interactive terminal session, Claude Code registers the official marketplace, `claude-plugins-official`. It downloads the catalog from `downloads.claude.ai` and, if that fails, clones it from `github.com`. [Which marketplaces and plugins auto-update](/docs/en/plugins/loading#which-marketplaces-and-plugins-auto-update) covers later refreshes.

`CLAUDE_CODE_DISABLE_NONESSENTIAL_TRAFFIC=1` doesn't stop the first registration. Either of these managed settings does:

* **A marketplace list**: a [`strictKnownMarketplaces`](/docs/en/plugins/org#allowlist-with-strictknownmarketplaces) allowlist that leaves the marketplace out, or a [`blockedMarketplaces`](/docs/en/plugins/org#blocklist-with-blockedmarketplaces) entry that names it
* **An environment variable**: `CLAUDE_CODE_DISABLE_OFFICIAL_MARKETPLACE_AUTOINSTALL` set to `"1"` in the managed [`env` block](/docs/en/plugins/org#turn-updates-off-for-the-whole-fleet)

The first registration can run before the developer signs in to the gateway, when no gateway policy has arrived. To cover that first start, deliver your choice in [client-side managed settings](/docs/en/claude-apps-gateway-config#client-side-managed-settings) as well as in the gateway policy's [`cli` or `code` block](/docs/en/claude-apps-gateway-config#what-goes-in-cli).

## Troubleshooting

For questions and feedback, use [Claude Code support](https://support.claude.com/en/collections/14445694-claude-code), or open an issue on the [Claude Code GitHub repository](https://github.com/anthropics/claude-code/issues). You can also contact your Anthropic account team. When reporting a problem, include:

* **Gateway issue**: the gateway's stderr for the relevant window, your `gateway.yaml` with secrets redacted, the gateway version, shown on the landing page at `/` and in the `x-cc-gateway-version` response header on `/managed/settings`, and what changed recently
* **Login issue**: the developer runs `claude --debug-file ./claude-debug.txt`, reproduces, and sends that file plus the gateway's audit log for the same window
* **Inference issue**: the model requested, the upstreams configured, and the gateway's audit log for the request

The gateway's stderr includes the audit event stream, the audit log records developer identities, and the debug file records hook and MCP server output from the developer's machine. Review and redact these before posting to a public issue.

### Login and startup errors

Developers see these errors when they start or use Claude Code or Claude Desktop, or run `/login`:

| Symptom | Cause | Fix |
| - | - | - |
| A developer's `/login` shows the standard account picker instead of the **Cloud gateway** screen | `forceLoginMethod` or `forceLoginGatewayUrl` isn't set in managed settings on that machine | Deploy the [managed settings file](/docs/en/claude-apps-gateway#set-the-gateway-url) to the device |
| A developer's requests fail with `Not signed in to the Cloud gateway — run /login.` | The machine's managed settings set `forceLoginMethod: "gateway"` or `forceLoginGatewayUrl`, and the session has no gateway sign-in. A leftover claude.ai login doesn't satisfy the requirement. | Have the developer run `/login` and complete the gateway sign-in. See also [Administrator policy requires a Cloud gateway sign-in](/docs/en/errors#administrator-policy-requires-a-cloud-gateway-sign-in). |
| Claude Desktop reports that its bootstrap configuration couldn't be fetched | `/user/bootstrap` returned 404. The policy matching the user doesn't carry a `desktop` key, or no policy matched. | Add a `desktop` block to the policy that matches the user, or to the `match: {}` base layer; an empty `desktop: {}` suffices. See [Claude Desktop overlay](/docs/en/claude-apps-gateway-config#claude-desktop-overlay). |
| Startup shows `Gateway login is configured in managed settings, but this Claude Code build does not include Cloud gateway support.` | The installed Claude Code build predates gateway support | Have the developer update Claude Code to a release that includes Cloud gateway support |
| Startup exits with `Administrator policy requires a Cloud gateway sign-in on this machine` | The developer's environment sets `ANTHROPIC_API_KEY` or `ANTHROPIC_AUTH_TOKEN`, their settings configure an [`apiKeyHelper`](/docs/en/settings-reference#apikeyhelper), or an API key from an earlier Claude Console login is still saved | Have the developer clear each that applies: unset the variable, remove the `apiKeyHelper` entry, or run `claude auth logout` to remove the saved key. A session that selects a cloud provider with `CLAUDE_CODE_USE_*` then starts with no sign-in; otherwise, have them start `claude` and sign in with `/login`. See also [Administrator policy requires a Cloud gateway sign-in](/docs/en/errors#administrator-policy-requires-a-cloud-gateway-sign-in). |
| Startup or `/login` reports `Claude Code may not be enabled for your organization` after a 403 on the managed settings load | The gateway, or something in front of it, answered the `/managed/settings` request with 403. The gateway's own settings route never answers 403. The status comes from the [`access_control`](/docs/en/claude-apps-gateway-config#http-tuning) IP checks or from a proxy or WAF in front of the gateway. The audit log records an IP-check denial as `access.denied` with the reason. The developer stays signed in. | Check the audit log for `access.denied` at the time of the failure and fix the `access_control` lists or the front end, then have the developer start `claude` again |
| CLI `/login`: `The gateway is limiting sign-in attempts right now`, or `Request failed with status code 429` on older versions. The `/device` page may show `Too many attempts` to developers who haven't tried before | The per-IP sign-in rate limit was reached. Either `listen.trusted_proxies` doesn't cover the load balancer, so every developer shares its address, or many developers share a NAT or VPN egress address. Audit events with `result: rate_limited` show the same one or few `client_ip` values. | If the load balancer [belongs in `listen.trusted_proxies`](/docs/en/claude-apps-gateway-config#listen), list it first. Then raise `rate_limits` if developers still share addresses. See [Large rollouts](#large-rollouts). |
| CLI `/login`: `Gateway hosts must be on your organization's private network; <host> resolves to the public (or unrecognized) address <ip>` | The gateway hostname resolves to at least one public IP address. Claude Code checks each resolved address and requires every one to be private. A common cause is a dual-stack name where one family resolves to a public address, including AWS internal dual-stack load balancers, which return public-range AAAA addresses. | Have the gateway name resolve only to private addresses on developer machines. For a dual-stack name, drop the public-range record or serve a separate internal-only DNS name. See the [private-network prerequisite](/docs/en/claude-apps-gateway#prerequisites). If the address is public space your organization owns and uses internally, [declare that block](/docs/en/claude-apps-gateway#allow-a-gateway-on-public-address-space-you-own) instead. |
| CLI `/login`: `Gateway login would go through proxy <proxy>, which is not on a private network` | An `HTTPS_PROXY` or `HTTP_PROXY` applies to the gateway host and the proxy's hostname resolves to a public address. A proxy whose host resolves only to private addresses is allowed and doesn't trigger this error | Add the gateway host to `NO_PROXY` on the developer's machine so the connection is direct, or use a proxy whose hostname resolves to private addresses. The message names the exact `NO_PROXY` entry to add |
| CLI `/login`: `Claude Code only signs in to <host> from inside its declared network <block> (managed settings), and this machine is connecting from <ip>, outside it` | The developer's machine reached the gateway from outside the block declared in [`gatewayInternalNetworks`](/docs/en/claude-apps-gateway#allow-a-gateway-on-public-address-space-you-own): a VPN address pool, a container or WSL2 NAT segment, or a network that isn't yours | Have the developer run `/login` from the host OS on your network. If the address shown is also your organization's own public space, replace the gateway's entry with a block that covers both, up to `/8`. If no block covers both, see [Choose an address for the gateway](#choose-an-address-for-the-gateway) |
| CLI `/login`: `Every address for gateway host <host> must be inside its declared network <block>, and it also resolves to <ip>` | The gateway's name resolves to an address outside the block declared in [`gatewayInternalNetworks`](/docs/en/claude-apps-gateway#allow-a-gateway-on-public-address-space-you-own): a second site, or an IPv6 record on a dual-stack name. Under a declared block every record must be inside that one IPv4 block, private and IPv6 addresses included | Publish only records inside the block for the gateway name on developer machines, or serve a separate internal-only name |
| CLI `/login`: `<host> is on the declared network <block>, which Claude Code checks over a direct connection, not through an HTTP proxy` | An `HTTPS_PROXY` or `HTTP_PROXY` applies to a gateway on a declared block | On the developer's machine, add the `NO_PROXY` entry the message names |
| CLI `/login`: a message starting `gatewayInternalNetworks in managed settings` | The value breaks one of the [validation rules](/docs/en/claude-apps-gateway#allow-a-gateway-on-public-address-space-you-own), and the message names which. Until you fix it, Claude Code refuses new gateway sign-ins on the machine | In the managed settings source you deploy, correct the entry the message names, then rerun `/login` |
| CLI `/login`: `Could not resolve the configured HTTP proxy` | The hostname in `HTTPS_PROXY` or `HTTP_PROXY` doesn't resolve from the developer's machine, typically because it isn't connected to the corporate network | Have the developer connect to your network or VPN and retry, or fix the proxy URL |
| CLI `/login`: `Could not resolve gateway host <host>` | The machine can't resolve the gateway's internal DNS name, typically because it isn't on the corporate network | Have the developer connect to your network or VPN, then retry `/login` |

If a developer sees `couldn't load your organization's managed settings` after a gateway sign-in, Claude Code names the reason, restarts in place, and resumes the conversation. If it can't restart, for example in a background session, it ends the session and keeps the sign-in.

### Boot and database errors

These errors appear when the gateway starts or connects to Postgres:

| Symptom | Cause | Fix |
| - | - | - |
| Boot exits with a config validation error naming `store.postgres_url` | No Postgres configured | Set `store.postgres_url`. For local development, use a throwaway container: `docker run --rm -p 127.0.0.1:5432:5432 -e POSTGRES_HOST_AUTH_METHOD=trust postgres`. |
| Boot exits: `store.postgres_url in <path> is not a URL the gateway can read`, or before v2.1.290 a bare `Invalid URL` or `URI error` | The URL can't be parsed, for example because it lists more than one host or its password has an unencoded `/`, `?`, `#`, or `%` | Name [one host](#postgres), and move the password into [`store.password`](/docs/en/claude-apps-gateway-config#store) |
| Boot exits: `requires the native binary` | Running under Node instead of the native binary | Install Claude Code with one of the [standalone install methods](/docs/en/setup) |
| Boot exits with an OIDC discovery error after `config.load` | `oidc.issuer` unreachable, or TLS chain not trusted | Check the issuer is reachable from the pod and serves `/.well-known/openid-configuration`. Set `ca_cert_pem` for private PKI. If the pod reaches the IdP only through a forward proxy, set [`oidc.use_proxy: true`](/docs/en/claude-apps-gateway-config#idp-requests-through-a-forward-proxy); on versions before v2.1.227, give the pod a direct route to each of the IdP's endpoints instead. If the pod also can't resolve the IdP's hostname, or the proxy refuses `CONNECT` to an IP address, see [Proxy-only egress](/docs/en/claude-apps-gateway-config#proxy-only-egress), which requires v2.1.277 or later. |
| After you upgrade the gateway to v2.1.354 or later, it exits at startup with one of these errors: `Client network socket disconnected before secure TLS connection was established` `outgoing request timed out after 3500ms` `SSLV3_ALERT_ILLEGAL_PARAMETER` | The gateway opens TLS connections with a P-384 key exchange in place of X25519, and a server or proxy closes or ignores them | To go back to X25519, add `CLAUDE_GATEWAY_KEY_EXCHANGES=X25519MLKEM768:X25519:P-256:P-384:MLKEM1024` to the gateway's [environment variables](/docs/en/env-vars) |
| Boot exits with a Postgres permission error | The database role lacks DDL rights on its schema | Grant the role `CREATE` on the gateway's schema. If the error is `must be owner of table`, also make the role the owner of [the gateway's tables](#postgres). |
| Log: `remaining connection slots are reserved` or `sorry, too many clients already`, from PostgreSQL. It shows in running replicas' `postgres connection closed` warnings, or in a new replica's boot log. | The replicas ask for more connections than the database has left for the gateway, and PostgreSQL refuses the extra ones | Make the total fit, as [Size the connection pool](#size-the-connection-pool) describes |
| Log: `could not connect to Postgres at boot, attempt 1 of 3`, with a reason other than `remaining connection slots are reserved` | The database wasn't reachable yet when the gateway started, for example on a cold instance whose network is still coming up | If the gateway then finishes booting, no action is needed. If it exits with `could not connect to Postgres`, check `store.postgres_url`, including that it names one host, and the network path to the database. If the attempts time out rather than being refused, raise [`store.connect_timeout_seconds`](/docs/en/claude-apps-gateway-config#store) to give each one longer. |
| Log: `Postgres <version> is below the supported floor` | The database runs a PostgreSQL version older than your gateway version supports. The gateway keeps running. | Upgrade the database. On PostgreSQL 11, 12, or 13, you can instead upgrade the gateway to meet the [PostgreSQL requirement](/docs/en/claude-apps-gateway#prerequisites). |

### Sign-in callback and session errors

These errors appear after a developer signs in at the IdP:

| Symptom | Cause | Fix |
| - | - | - |
| `/oauth/callback` shows "Sign-in could not be completed" and the terminal shows `Sign-in was denied in the browser.` | The gateway refused the sign-in during the callback | Read the reason after `token exchange failed` in the gateway log or in the `session.mint` audit event. For `user is not a member of an allowed group`, add the developer to a group in [`oidc.allowed_groups`](/docs/en/claude-apps-gateway-config#oidc). For other reasons, see the next rows. |
| `/oauth/callback` shows "Sign-in could not be completed" | Email domain rejected, id_token validation failed, or `email_verified` is explicitly `false`, which the gateway always rejects with no override | Check `allowed_email_domains` and that the IdP returns a verified `email` claim. For `email_verified: false`, fix the IdP-side verification. If your IdP emits email under a different claim name, set `oidc.email_claim`. |
| Log: `token exchange failed request_id=<id>: id_token missing email claim` | The IdP isn't including `email` in the id_token by default. This rejection fires only when `allowed_email_domains` is set; without it, a missing email mints a session with no email | Configure the IdP to emit `email` in the id_token. Okta: add `email` to a custom authorization server's ID-token claims. Entra: add `email` as an optional claim on the app registration. PingFederate: enable an OpenID Connect Policy that emits `email`. If the IdP serves `email` from the userinfo endpoint but won't include it in the id_token, such as the Okta org authorization server, set `oidc.userinfo_fallback: true`. |
| Log: `refresh failed request_id=<id>: invalid_token (…) (at userinfo_no_id_token, …)`, and developers see `Cloud gateway session expired` every `session.ttl_hours` | The IdP accepted the refresh token but returned no id_token with it, so the gateway asked the IdP's userinfo endpoint for the user's claims. The IdP rejected the refreshed access token there. The gateway answers `temporarily_unavailable`, so Claude Code keeps the refresh token but can't renew the session. Gateway versions before v2.1.260 log the same line without the `(at …)` detail. | Set [`oidc.scope_on_refresh: true`](/docs/en/claude-apps-gateway-config#oidc), available in gateway v2.1.260 or later, so the refresh request asks for `openid` again. Some IdPs, such as Okta, return an id_token on refresh only when asked. On PingFederate, enable **Return ID Token On Refresh Grant** under **Applications > OAuth > OpenID Connect Policy Management** instead. The key doesn't change PingFederate's behavior. For other IdPs that still omit it, check whether the userinfo endpoint accepts access tokens issued by a refresh. As a stopgap, raise [`session.ttl_hours`](/docs/en/claude-apps-gateway-config#session). See [Identity provider setup](#identity-provider-setup) for the deprovisioning tradeoff. |
| Log: `ANTHROPIC_BEDROCK_BASE_URL is set in the gateway's environment, but the gateway does not read it`, or the same for `ANTHROPIC_VERTEX_BASE_URL` or `ANTHROPIC_FOUNDRY_BASE_URL` | Model requests to that provider's upstreams with no [`base_url`](/docs/en/claude-apps-gateway-config#upstreams) go to its default endpoint | To use the variable's URL, copy it into the `base_url` key of each upstream that the warning names. Otherwise, remove the variable. |
| A developer signs in, then every request from that session fails with a `431` error | The session token in every request's `Authorization` header lists the developer's IdP groups, so for a developer in many groups the headers can total more than the gateway accepts | See [Request headers too large after sign-in](#request-headers-too-large-after-sign-in) for which limit applies and what to change |

### Scope, browser, and redirect errors

These errors come from OIDC scopes, the browser, or the redirect back to the gateway:

| Symptom | Cause | Fix |
| - | - | - |
| IdP error: unknown or unsupported scope | The IdP rejects scopes it doesn't recognize | Set `oidc.scopes` to exactly the list your IdP accepts; it must include `openid`. The default is `openid profile email offline_access`. |
| Sessions don't silently renew after setting `oidc.scopes` | The override omits `offline_access` | Add `offline_access` back if your IdP supports it |
| Browser shows "This request came from another site and was blocked" | Cross-site form POST, blocked as CSRF protection. Expected for embedded or proxied pages | Open the verification link directly |
| Chrome blocks the Approve button with "Refused to send form data … violates … Content Security Policy directive: form-action", but the same page works in Safari or Firefox | Chrome enforces `form-action` against the entire redirect chain. Your IdP redirects onward to a second host that isn't allowlisted. | Add each additional origin in the redirect chain to `oidc.form_action_origins`. Open Chrome DevTools → Console on the Approve page to see which origin was blocked. |
| Sign-in completes at the IdP but the callback fails, with a CSP error in Chrome or "this sign-in link has expired" in Safari | The IdP returned the code via `response_mode=form_post`, which auto-submits it cross-origin via POST to `/oauth/callback` | Make sure your IdP honors `response_mode=query`, which the gateway requests |
| Login works locally but fails behind an ALB | `public_url` still names the local or inner `http://` origin, so the IdP gets the wrong `redirect_uri` | Set `listen.public_url` to the external `https://` origin and register `<public_url>/oauth/callback` with the IdP |

### Inference and telemetry errors

These errors affect requests from signed-in developers:

| Symptom | Cause | Fix |
| - | - | - |
| Every Amazon Bedrock request returns 502; log shows `Could not load credentials from any providers` | On EC2, IMDSv2's default hop limit of 1 blocks the instance-metadata request from inside the container | Raise the hop limit with `aws ec2 modify-instance-metadata-options --instance-id <id> --http-put-response-hop-limit 2`, or set it in the launch template. The change applies to every container on the instance, so prefer ECS task roles where available, or apply it on a dedicated gateway instance. |
| Log: a warning that contains `upstream <name>: Google issued an access token that expires in <N>s`, on an upstream whose Google credentials file has type `external_account` | Requests succeed until that access token expires, then fail unless the token `credential_source` points to was renewed first. | If a process writes that token to a file, have it write a new one more than five minutes before the old one expires |
| After you upgrade the gateway to v2.1.354 or later, requests fail or hang. The log shows `all upstreams failed`, for example after one of these errors: `ECONNRESET: The socket connection was closed unexpectedly` `EPROTO: The TLS handshake failed` | The gateway opens TLS connections with a P-384 key exchange in place of X25519, and an upstream or proxy closes or ignores them | To go back to X25519, add `CLAUDE_GATEWAY_KEY_EXCHANGES=X25519MLKEM768:X25519:P-256:P-384:MLKEM1024` to the gateway's [environment variables](/docs/en/env-vars) |
| At peak load, responses are slow to start or appear to hang, or fail with a 502 `all upstreams failed` while the upstream is healthy | A replica has more requests open than it sends upstream at once, so the extra requests wait inside the gateway. The log shows a warning that contains `client requests are open`. | Add replicas, or raise the limit on each replica. See [Concurrent upstream requests](#concurrent-upstream-requests). |
| On an upstream other than `provider: anthropic`, a turn with a long thinking pause fails. The proxy in front of the gateway logs one or two requests, each open for about 12.5 minutes, then a run of `504` errors | Claude Code ended a stream that had delivered its first response event and then carried only keepalive pings | Raise `CLAUDE_STREAM_IDLE_TIMEOUT_MS` for your developers. See [Long thinking ends in proxy timeouts](#long-thinking-ends-in-proxy-timeouts). |
| On `provider: anthropic`, a turn with a long thinking pause fails. The proxy logs one or two requests, each open for about 20 minutes, then `502` or `504` errors | Claude Code ended a stream that had delivered its first response event and then carried only keepalive pings. It re-sent the request without streaming. Each reply takes longer than the gateway's `timeouts.upstream_ttfb_ms` wait or the proxy's timeout. | Raise `CLAUDE_STREAM_IDLE_TIMEOUT_MS` for your developers. See [Long thinking on an Anthropic API upstream](#long-thinking-on-an-anthropic-api-upstream). |
| A developer's requests fail with `API Error: 400 you aren't in a group that can use this gateway. Ask your administrator to add you to one` | Every upstream has a [`groups` list](/docs/en/claude-apps-gateway-config#what-happens-when-a-developer-is-in-no-listed-group), and the developer's session carries none of the listed groups. | Add the developer to a listed group in your IdP, or list an upstream with no `groups` last to serve everyone else. The gateway reads groups again at the developer's next token refresh. If the IdP omitted groups and its userinfo endpoint returns them, set [`oidc.userinfo_fallback: true`](/docs/en/claude-apps-gateway-config#oidc). |
| A `400` that starts with a field path, such as `tools.0.model:`, and contains `is not in your role's availableModels allowlist`, `is blocked by your role's deniedModels denylist`, `is not in the operator's model allowlist`, or `refused by this gateway:` | The gateway refused that field's model or value | To allow the model, edit the list the message names in the [`managed`](/docs/en/claude-apps-gateway-config#managed) policy that sets the developer's list. For `deniedModels`, edit every policy that applies. For the operator's allowlist, edit [`models`](/docs/en/claude-apps-gateway-config#models). For `refused by this gateway:`, have the developer fix the request field at that path. |
| Audit log shows `auth.denied` with `reason: invalid_token` on `/v1/logs` or `/v1/metrics` | You set [`otelHeadersHelper`](/docs/en/settings-reference#otelheadershelper) in a machine's managed settings. In a Claude Desktop session on that machine, Claude Code sends the `Authorization` header from the helper to the gateway's telemetry relay in place of the session token. With a Claude Code version before v2.1.307 bundled in Desktop, an `Authorization` header in `OTEL_EXPORTER_OTLP_HEADERS` or a per-signal form in those settings causes the same denial. | Remove the helper from those settings. For a bundled version before v2.1.307, remove the variable. |

### Certificate errors

These errors concern the TLS certificate Claude Code receives when it connects to the gateway:

| Symptom | Cause | Fix |
| - | - | - |
| Developer sees the trust prompt repeatedly | TLS cert is rotating per replica or per request | Use a stable cert at the ingress, or terminate TLS once and run replicas over plain HTTP internally |
| CLI `/login`: "Could not verify the gateway's TLS certificate" or `SELF_SIGNED_CERT_IN_CHAIN` | Gateway's TLS chain is signed by a private CA not in the CLI host's trust store | Claude Code reads the OS trust store by default on the native binary and on Node 22.15 or later; [`CLAUDE_CODE_CERT_STORE`](/docs/en/network-config#ca-certificate-store) controls this behavior. If the CA is installed in the OS trust store, ensure developers are on a current runtime. Otherwise set `NODE_EXTRA_CA_CERTS` to the CA certificate PEM before launching. The first-connect fingerprint prompt still applies. |
| CLI `/login` completes the browser sign-in, then the session ends with `Cloud gateway sign-in was not completed` and a TLS certificate mismatch | On the first request after sign-in, the gateway presented a certificate that doesn't match the fingerprint Claude Code pinned, so Claude Code kept no gateway credential. The usual causes are replicas behind one address that serve different certificates, or something on the network path that intercepts TLS. | Serve one certificate for the hostname, for example by terminating TLS once at the ingress, then have the developer run `/login` again. If that certificate differs from the pinned one, Claude Code shows the [trust prompt](/docs/en/claude-apps-gateway#connect-developers) again with a warning that the certificate changed. |
| CLI `/login` stops with `The gateway's TLS certificate changed during sign-in: it no longer matches the one you trusted` | A sign-in request reached a server whose certificate doesn't match the one the developer accepted when `/login` started: replicas behind one address serving different certificates, TLS interception on the path, or a certificate rotation while the sign-in was in progress. | Serve one certificate for the hostname, then have the developer start the sign-in again and review the new certificate at the [trust prompt](/docs/en/claude-apps-gateway#connect-developers). |

### Request headers too large after sign-in

A developer's requests can fail with a `431` error after sign-in when the developer belongs to many IdP groups.

The gateway answers `431` when a request's headers total more than 256 KiB, or more than [`limits.max_request_header_bytes`](/docs/en/claude-apps-gateway-config#http-tuning) if you set it. It writes no log line or audit event for these requests. Gateway versions before v2.1.284 answer `431` above 16 KiB.

Start with the first of these that applies to your gateway:

* **Gateway older than v2.1.284**: upgrade the gateway
* **`limits.max_request_header_bytes` set**: raise the value or remove the key
* **Neither applies, or `431` continues afterward**: have your IdP emit fewer groups. [Identity provider setup](#identity-provider-setup) covers how Okta, Microsoft Entra ID, and Google Workspace supply groups

When you trim the groups claim, keep the groups named in these settings:

* **[`oidc.allowed_groups`](/docs/en/claude-apps-gateway-config#oidc)**: decides who can sign in
* **[`admin.admin_groups`](/docs/en/claude-apps-gateway-config#admin)**: decides who can call the admin API with their gateway session
* **`match.groups` in [`managed.policies`](/docs/en/claude-apps-gateway-config#managed)**: decides which policy applies to a developer
* **`groups` on an [upstream](/docs/en/claude-apps-gateway-config#send-each-team-to-its-own-upstream)**: decides which upstreams serve a developer
* **`rbac_group` [spend caps](/docs/en/claude-apps-gateway-spend-limits)**: decide which group caps apply to a developer
* **`attributionProject` in [Claude Code settings](/docs/en/claude-apps-gateway-spend-limits#log-spend-by-group)**: names the group that each developer's spend is logged under

### Long thinking ends in proxy timeouts

If your upstream is `provider: anthropic`, use [Long thinking on an Anthropic API upstream](#long-thinking-on-an-anthropic-api-upstream) instead.

If turns fail after long thinking and your proxy logs one or two roughly 12.5-minute requests followed by a run of `504` errors, raise [`CLAUDE_STREAM_IDLE_TIMEOUT_MS`](/docs/en/env-vars) in a gateway policy.

Claude Code ends the long stream, then retries without streaming:

* **Each long request**: a stream that delivers its first response event, `message_start`, and then only pings while Claude thinks. With default settings, Claude Code ends that stream after about 12.5 minutes.
* **The `504` errors**: Claude Code re-sends the request [without streaming](/docs/en/errors#streaming-response-ended-before-any-complete-data-was-received), then retries. A slow reply to one of those requests hits the proxy's timeout.

If you raise only the proxy's timeout, requests without streaming still fail once a reply takes longer than Claude Code's own wait, 300 seconds by default.

#### Confirm the cause

Have a developer reproduce the failure with `claude --debug-file ./claude-debug.txt`, then search that file for this line:

```text theme={null}
Error streaming, falling back to non-streaming mode: Stream idle timeout - no chunks received
```

If your developers already set [`CLAUDE_CODE_DISABLE_NONSTREAMING_FALLBACK`](/docs/en/env-vars) to `1`, you see no requests without streaming, and the turn ends with `API Error: Stream idle timeout - no chunks received`. The same fix applies.

#### Pick a value

Pick a `CLAUDE_STREAM_IDLE_TIMEOUT_MS` value that keeps the stream open through your longest thinking pause, or start with `1800000` if you don't know it.

A stream can stay on pings alone for about 7.5 minutes longer than the value:

| `CLAUDE_STREAM_IDLE_TIMEOUT_MS` | A stream can stay on pings alone for |
| - | - |
| `300000`, the default | About 12.5 minutes |
| `900000` | About 22.5 minutes |
| `1800000` | About 37.5 minutes |

If an upstream hangs while the gateway keeps sending pings, plan for up to two streams of that length before Claude Code gives up on streaming.

#### Deliver the value in a policy

Before you add the first policy that delivers settings, read [How Claude Code combines managed sources](/docs/en/managed-settings#how-claude-code-combines-managed-sources). By default, that policy turns off most MDM and `managed-settings.json` settings.

Add the `env` entry to each policy in `gateway.yaml` that already delivers Claude Code settings to the developers you want to cover. Put it under the `code`, `cli`, or `settings` key that policy already has. See [`managed`](/docs/en/claude-apps-gateway-config#managed) for how policies match and inherit.

This example adds the entry to a `match: {}` policy keyed `cli`:

```yaml theme={null}
managed:
  policies:
    - match: {}
      cli:
        env:
          CLAUDE_STREAM_IDLE_TIMEOUT_MS: "1800000"
```

With the `cli` key, you cover terminal, IDE extension, and Agent SDK sessions. For Claude Desktop's Code tab, see [Choose `cli` or `code`](/docs/en/claude-apps-gateway-config#choose-cli-or-code).

Restart the gateway so that it reads the edited file. Then have developers restart Claude Code to get `CLAUDE_STREAM_IDLE_TIMEOUT_MS`.

### Long thinking on an Anthropic API upstream

If `provider: anthropic` is the model's only upstream and your proxy logs one or two roughly 20-minute requests followed by `502` or `504` errors, raise [`CLAUDE_STREAM_IDLE_TIMEOUT_MS`](/docs/en/env-vars) in a gateway policy. Leave [`timeouts.upstream_ttfb_ms`](/docs/en/claude-apps-gateway-config#http-tuning) as it is for this fix.

[Confirm the cause](#confirm-the-cause), then pick the value whose time covers your longest thinking pause: about 20 minutes at the default, 30 at `900000`, and 45 at `1800000`. Then follow [Deliver the value in a policy](#deliver-the-value-in-a-policy).

## Related

* [Claude apps gateway overview](/docs/en/claude-apps-gateway): quickstart and developer connection
* [Configuration reference](/docs/en/claude-apps-gateway-config): every `gateway.yaml` option