# Deploy Claude apps gateway on AWS
Source: https://code.claude.com/docs/en/claude-apps-gateway-on-aws

A worked example of running Claude apps gateway on AWS: ECS Fargate or EKS, Amazon RDS for PostgreSQL, AWS Secrets Manager, and IAM-role auth to Amazon Bedrock.

> [!NOTE]
>
> This page walks through one way to run Claude apps gateway on AWS. The configuration is a working example for customer-managed infrastructure rather than a supported production deployment; use it to see how the pieces fit together before adapting it to your own environment. For the platform-agnostic requirements, see the [deployment guide](/docs/en/claude-apps-gateway-deploy).

This example provisions Claude apps gateway on AWS with Amazon Bedrock as the model upstream, using either [Amazon ECS](https://aws.amazon.com/ecs/) on [AWS Fargate](https://aws.amazon.com/fargate/) or [Amazon EKS](https://aws.amazon.com/eks/) for compute. [Okta](https://www.okta.com/) is the example identity provider (IdP), but any OpenID Connect (OIDC) compliant IdP works; see [Identity provider setup](/docs/en/claude-apps-gateway-deploy#identity-provider-setup) for per-IdP details.

> [!NOTE]
>
> Bedrock isn't the only Claude upstream on AWS. The gateway also supports Claude Platform on AWS, the Anthropic-operated Claude API with AWS authentication and AWS Marketplace billing, in place of Bedrock or alongside it. Its upstream entry, credentials, and IAM permissions differ from this page's Bedrock-scoped ones; the [Claude Platform on AWS upstream reference](/docs/en/claude-apps-gateway-config#claude-platform-on-aws) covers what changes, and the rest of this page applies unchanged.

## Architecture

Claude apps gateway runs as a private HTTPS endpoint on your network that developers sign in to through your IdP. Their Claude Code sessions reach Claude models on Amazon Bedrock through the gateway's IAM role, so no model credentials land on developer machines.

![Diagram of Claude apps gateway on AWS: Claude Code clients connect over HTTPS to an internal Application Load Balancer fronting the gateway (ECS Fargate or EKS), which runs in private subnets alongside an Amazon RDS for PostgreSQL instance for session state. The gateway signs users in via OIDC against the corporate IdP, reads secrets from AWS Secrets Manager, forwards model requests to Amazon Bedrock using its IAM role, and pulls its image from Amazon ECR at deploy.](https://mintcdn.com/claude-code/gL7ZNMqlDOLl_1GR/images/claude-gateway-aws-architecture.svg?fit=max\&auto=format\&n=gL7ZNMqlDOLl_1GR\&q=85\&s=2b2c53a5972f2c9c4fde9e0911bb0b3c)

The example architecture, with Amazon Bedrock as the model upstream. A Claude Platform on AWS upstream occupies the same position.

The example uses these AWS resources:

* **Amazon ECS on AWS Fargate** service or **Amazon EKS** Deployment running the gateway container
* **Amazon ECR** repository for the gateway image
* **Amazon RDS for PostgreSQL** instance in private subnets, not publicly accessible, for the gateway's [store](/docs/en/claude-apps-gateway-config#store)
* **AWS Secrets Manager** secrets for the JWT signing key, the OIDC client secret, and the Postgres URL
* **IAM role** with `bedrock:InvokeModel`, `bedrock:InvokeModelWithResponseStream`, and `bedrock:CountTokens`, attached as the ECS task role or bound via IAM Roles for Service Accounts (IRSA) on EKS
* **Internal Application Load Balancer** for HTTPS

## Prerequisites

Have these in place before you start:

* An AWS account with permission to create the [example's resources](#architecture)
* The [AWS CLI v2](https://docs.aws.amazon.com/cli/latest/userguide/getting-started-install.html) installed and [authenticated](https://docs.aws.amazon.com/cli/latest/userguide/cli-chap-authentication.html), and [Docker](https://docs.docker.com/get-started/get-docker/) installed locally
* A [VPC](https://docs.aws.amazon.com/vpc/latest/userguide/what-is-amazon-vpc.html) with at least two [private subnets](https://docs.aws.amazon.com/vpc/latest/userguide/configure-subnets.html) in different Availability Zones, with outbound internet access through a [NAT gateway](https://docs.aws.amazon.com/vpc/latest/userguide/vpc-nat-gateway.html); the internal load balancer needs subnets in two AZs, and the gateway needs egress to Bedrock and your IdP
* An Okta OIDC web application with redirect URI `https://<gateway-host>/oauth/callback`; see [Identity provider setup](/docs/en/claude-apps-gateway-deploy#identity-provider-setup)
* A TLS hostname for the gateway, typically an internal DNS name in a [Route 53 private hosted zone](https://docs.aws.amazon.com/Route53/latest/DeveloperGuide/hosted-zones-private.html) pointing at the load balancer, with an [ACM certificate](https://docs.aws.amazon.com/acm/latest/userguide/gs.html) for that name, imported or issued by [AWS Private CA](https://docs.aws.amazon.com/privateca/latest/userguide/PcaWelcome.html)

### Set your environment variables

The commands on this page read four values from your shell: `AWS_REGION`, `ACCOUNT_ID`, `VPC_ID`, and `PRIVATE_SUBNETS`.

Pick a US region where Bedrock serves the Claude models you need. The walkthrough relies on the gateway's built-in model catalog, which resolves to `us.anthropic.*` inference profiles, and the IAM policy grants those ARNs. In a non-US region, add a [`models:` block](/docs/en/claude-apps-gateway-config#models) with that geo's inference-profile IDs and change the IAM policy's ARN prefix to match.

If you don't have the VPC ID at hand, list your VPCs with `aws ec2 describe-vpcs`, then list that VPC's subnets to find two private ones in different Availability Zones:

```bash theme={null}
aws ec2 describe-subnets --filters "Name=vpc-id,Values=<your-vpc-id>" \
  --query 'Subnets[].{ID:SubnetId,AZ:AvailabilityZone,CIDR:CidrBlock}' --output table
```

Export all four before continuing:

```bash theme={null}
export AWS_REGION=us-east-1   # a US region where Bedrock serves the Claude models you need
export ACCOUNT_ID="$(aws sts get-caller-identity --query Account --output text)"
export VPC_ID=<your-vpc-id>
export PRIVATE_SUBNETS="<subnet-id-a> <subnet-id-b>"
```

## Deploy the gateway

The steps below provision the full deployment with `aws` commands.

**1. Create the security groups**

Three security groups chain the traffic path and allow only this inbound traffic:

* Your corporate network to the load balancer on 443
* The load balancer to the gateway on 8080
* The gateway to Postgres on 5432

Create the groups and their rules:

```bash theme={null}
ALB_SG="$(aws ec2 create-security-group --group-name claude-gateway-alb \
  --description "Claude gateway ALB" --vpc-id "$VPC_ID" \
  --query GroupId --output text)"
GW_SG="$(aws ec2 create-security-group --group-name claude-gateway-svc \
  --description "Claude gateway service" --vpc-id "$VPC_ID" \
  --query GroupId --output text)"
DB_SG="$(aws ec2 create-security-group --group-name claude-gateway-db \
  --description "Claude gateway Postgres" --vpc-id "$VPC_ID" \
  --query GroupId --output text)"

aws ec2 authorize-security-group-ingress --group-id "$ALB_SG" \
  --protocol tcp --port 443 --cidr <your-corporate-cidr>
aws ec2 authorize-security-group-ingress --group-id "$GW_SG" \
  --protocol tcp --port 8080 --source-group "$ALB_SG"
aws ec2 authorize-security-group-ingress --group-id "$DB_SG" \
  --protocol tcp --port 5432 --source-group "$GW_SG"
```

On EKS, `$ALB_SG` and `$GW_SG` go unused. The EKS tab of the deploy step covers what replaces them.

**2. Create the IAM roles and submit the use case form**

The gateway runs with a dedicated task role whose only permission is invoking Claude models on Bedrock. Per the [Bedrock upstream reference](/docs/en/claude-apps-gateway-config#amazon-bedrock), the policy must cover both the cross-region inference-profile ARNs and the underlying foundation-model ARNs:

```bash theme={null}
cat > bedrock-invoke.json <<EOF
{
  "Version": "2012-10-17",
  "Statement": [{
    "Effect": "Allow",
    "Action": ["bedrock:InvokeModel", "bedrock:InvokeModelWithResponseStream", "bedrock:CountTokens"],
    "Resource": [
      "arn:aws:bedrock:${AWS_REGION}:${ACCOUNT_ID}:inference-profile/us.anthropic.*",
      "arn:aws:bedrock:*::foundation-model/anthropic.*"
    ]
  }]
}
EOF
cat > ecs-trust.json <<'EOF'
{
  "Version": "2012-10-17",
  "Statement": [{
    "Effect": "Allow",
    "Principal": { "Service": "ecs-tasks.amazonaws.com" },
    "Action": "sts:AssumeRole"
  }]
}
EOF

aws iam create-role --role-name claude-gateway-task \
  --assume-role-policy-document file://ecs-trust.json
aws iam put-role-policy --role-name claude-gateway-task \
  --policy-name bedrock-invoke --policy-document file://bedrock-invoke.json
```

ECS also needs an execution role, which the ECS agent itself uses to pull the image from ECR and inject the Secrets Manager values created later:

```bash theme={null}
aws iam create-role --role-name claude-gateway-execution \
  --assume-role-policy-document file://ecs-trust.json
aws iam attach-role-policy --role-name claude-gateway-execution \
  --policy-arn arn:aws:iam::aws:policy/service-role/AmazonECSTaskExecutionRolePolicy
cat > secrets-read.json <<EOF
{
  "Version": "2012-10-17",
  "Statement": [{
    "Effect": "Allow",
    "Action": ["secretsmanager:GetSecretValue", "secretsmanager:DescribeSecret"],
    "Resource": [
      "arn:aws:secretsmanager:${AWS_REGION}:${ACCOUNT_ID}:secret:gateway-jwt-secret-??????",
      "arn:aws:secretsmanager:${AWS_REGION}:${ACCOUNT_ID}:secret:gateway-oidc-client-secret-??????",
      "arn:aws:secretsmanager:${AWS_REGION}:${ACCOUNT_ID}:secret:gateway-postgres-url-??????"
    ]
  }]
}
EOF
aws iam put-role-policy --role-name claude-gateway-execution \
  --policy-name read-gateway-secrets --policy-document file://secrets-read.json
```

Keep one ARN per secret, with the trailing `-??????` that matches exactly the six random characters Secrets Manager appends. A `*` wildcard would also match other secrets in a shared account.

The IAM policy grants the gateway permission to call Bedrock, and Bedrock enables model access by default in commercial regions. The remaining account-level gate is Anthropic's one-time use case form: if no one in your account has submitted it, open the [Amazon Bedrock console](https://console.aws.amazon.com/bedrock/), select an Anthropic model from the Model catalog, and complete the form. Access is granted immediately after submission; see [Claude Code on Amazon Bedrock](/docs/en/amazon-bedrock#1-submit-use-case-details) for the AWS Organizations form and the IAM permissions the submitter needs.

The EKS track reuses both policy documents on an IRSA role instead of the two ECS roles; see the deploy step.

**3. Provision Amazon RDS for PostgreSQL**

The instance runs Postgres 16 in the private subnets, with no public address and storage encryption on.

First, create the subnet group that places the database in the private subnets, and a parameter group with `rds.force_ssl=1` so the server rejects plaintext connections:

```bash theme={null}
aws rds create-db-subnet-group --db-subnet-group-name claude-gateway-db \
  --db-subnet-group-description "Claude gateway" --subnet-ids $PRIVATE_SUBNETS

PG_VERSION=16
PG_FAMILY="postgres${PG_VERSION}"
aws rds create-db-parameter-group --db-parameter-group-name claude-gateway-db \
  --db-parameter-group-family "$PG_FAMILY" \
  --description "Claude gateway - require TLS on every connection"
aws rds modify-db-parameter-group --db-parameter-group-name claude-gateway-db \
  --parameters "ParameterName=rds.force_ssl,ParameterValue=1,ApplyMethod=immediate"
```

Then create the instance with a generated master password:

```bash theme={null}
PGPASS="$(openssl rand -hex 24)"
aws rds create-db-instance --db-instance-identifier claude-gateway-db \
  --engine postgres --engine-version "$PG_VERSION" \
  --db-instance-class db.t4g.micro \
  --allocated-storage 20 --db-name claude_gateway \
  --master-username gateway --master-user-password "$PGPASS" \
  --db-subnet-group-name claude-gateway-db \
  --db-parameter-group-name claude-gateway-db \
  --vpc-security-group-ids "$DB_SG" \
  --no-publicly-accessible --storage-encrypted
```

The literal `--master-user-password` argument is visible in the process table and in audit/EDR logs while the command runs. On a shared or monitored host, pass the password via `--cli-input-json` from a `0600` file instead, the way the bundle's `setup.sh` does.

Wait for the instance to come up, which can take several minutes, then read its private endpoint and assemble the connection string the gateway will use:

```bash theme={null}
aws rds wait db-instance-available --db-instance-identifier claude-gateway-db
DB_HOST="$(aws rds describe-db-instances --db-instance-identifier claude-gateway-db \
  --query 'DBInstances[0].Endpoint.Address' --output text)"
GATEWAY_POSTGRES_URL="postgres://gateway:${PGPASS}@${DB_HOST}:5432/claude_gateway?sslmode=verify-full"
```

With `sslmode=verify-full`, the gateway encrypts the connection and verifies the RDS server certificate's chain and hostname.

**4. Write gateway.yaml**

The `upstreams` block points at Bedrock with `auth: {}`, so the gateway authenticates via the AWS default credential chain from the task role on ECS or the IRSA role on EKS. See the [configuration reference](/docs/en/claude-apps-gateway-config) for every field.

Two `listen` fields describe what fronts the gateway:

* `public_url`: the external `https://` origin, required for any non-loopback bind; see the [`listen` reference](/docs/en/claude-apps-gateway-config#listen). The gateway builds the IdP `redirect_uri` and its discovery document only from this value, never from `X-Forwarded-*` headers.
* `trusted_proxies`: the front end's source ranges. The gateway honors `X-Forwarded-For` only when the TCP peer is in this list, then walks the chain past trusted hops, so per-IP sign-in rate limits and audit events record developer IPs instead of the load balancer's.

On both tracks the front end is an internal ALB, whose nodes take addresses from the subnets it's attached to. Set `trusted_proxies` to those subnets' CIDRs. This trusts every host in those subnets as a proxy. Keep the ALB's ingress source, your corporate CIDR, from overlapping them, and don't share the subnets with untrusted workloads that could spoof client IPs via `X-Forwarded-For`.

Save this config as `gateway.yaml`, with your own hostname, subnet CIDRs, Okta values, email domain, and region:

```yaml gateway.yaml theme={null}
listen:
  host: 0.0.0.0
  port: 8080
  public_url: https://claude-gateway.internal.example.com
  trusted_proxies: [<your-alb-subnet-cidrs>]

oidc:
  issuer: https://example.okta.com
  client_id: 0oa1example2
  client_secret: ${OIDC_CLIENT_SECRET}           # EKS: ${file:/secrets/oidc-client-secret}
  allowed_email_domains: [example.com]
  # The Okta org authorization server returns a thin id_token that omits
  # email and groups; the gateway fills them from /userinfo.
  userinfo_fallback: true
  # Okta emits groups only when the `groups` scope is requested and the
  # app's groups claim filter allows them.
  scopes: [openid, profile, email, offline_access, groups]

session:
  jwt_secret: ${GATEWAY_JWT_SECRET}              # EKS: ${file:/secrets/jwt-secret}
  ttl_hours: 8                                   # session lifetime; lower toward 1
                                                 # for tighter revocation

store:
  postgres_url: ${GATEWAY_POSTGRES_URL}          # EKS: ${file:/secrets/postgres-url}
  # readiness_grace_seconds: 300                 # keep passing the health check
                                                 # through an RDS failover

upstreams:
  - provider: bedrock
    region: <your-region>                        # match $AWS_REGION so the IAM
                                                 # policy's ARNs cover it
    auth: {}                                     # AWS default credential chain:
                                                 # ECS task role, or IRSA on EKS
```

> [!NOTE]
>
> Only the `oidc` block is Okta-specific. To use Microsoft Entra ID instead, set `issuer` to `https://login.microsoftonline.com/<tenant-id>/v2.0`, and remove the `userinfo_fallback` key and the `groups` scope. To match [`managed.policies`](/docs/en/claude-apps-gateway-config#managed) on Entra groups, see [Configure Microsoft Entra ID](/docs/en/claude-apps-gateway-deploy#configure-microsoft-entra-id).

**5. Store secrets in AWS Secrets Manager**

Create three secrets; the execution role from the IAM step can already read them:

```bash theme={null}
aws secretsmanager create-secret --name gateway-jwt-secret \
  --secret-string "$(openssl rand -base64 32)"
aws secretsmanager create-secret --name gateway-oidc-client-secret \
  --secret-string '<your-okta-client-secret>'
aws secretsmanager create-secret --name gateway-postgres-url \
  --secret-string "$GATEWAY_POSTGRES_URL"
```

Note the ARN each call prints; the ECS task definition references secrets by ARN.

> [!NOTE]
>
> Literal `--secret-string` arguments are visible in the process table and in audit/EDR logs while each command runs. On a shared or monitored host, put the value in a `0600` file and pass `--secret-string file://<path>` instead.

The `gateway.yaml` file contains no secret values, because every credential resolves at boot through [`${VAR}` or `${file:...}` expansion](/docs/en/claude-apps-gateway-config#secret-expansion).

The config and the secrets reach the container differently on each track:

* On ECS, the next step's build copies `gateway.yaml` into the image, and the task definition injects the three secrets as environment variables.
* On EKS, mount `gateway.yaml` from a ConfigMap and the secrets as files at `/secrets`, referenced as `${file:/secrets/...}`. Source the Kubernetes Secrets from Secrets Manager with External Secrets Operator or the Secrets Store CSI driver's AWS provider, or create them directly with `kubectl`.

**6. Build and push the image to Amazon ECR**

Build the image per the [container image requirements](/docs/en/claude-apps-gateway-deploy#container-image), placing the `linux-x64` glibc binary at `./claude` in the build context.

Write your own Dockerfile or start from the bundle's [`Dockerfile`](https://github.com/anthropics/claude-code/blob/main/examples/gateway/aws/Dockerfile), which copies the filled-in `gateway.yaml` from the previous steps into the image at `/etc/claude/gateway.yaml`. On ECS, your own Dockerfile must also copy the file to that path.

The image also needs the AWS RDS certificate bundle as the trust anchor for the connection string's `sslmode=verify-full`.

AWS rotates the certificate bundle, so download it into the build context for each build:

```bash theme={null}
curl -fL --proto '=https' -o rds-global-bundle.pem \
  https://truststore.pki.rds.amazonaws.com/global/global-bundle.pem
```

If you write your own Dockerfile, add the two lines that copy and trust the certificate bundle:

```dockerfile theme={null}
COPY rds-global-bundle.pem /etc/claude/rds-global-bundle.pem
ENV NODE_EXTRA_CA_CERTS=/etc/claude/rds-global-bundle.pem
```

Create the ECR repository and sign Docker in to it. Immutable tags mean the `<version>` tag the deploy step pins cannot later be silently re-pointed at a different image:

```bash theme={null}
aws ecr create-repository --repository-name claude-gateway \
  --image-tag-mutability IMMUTABLE \
  --image-scanning-configuration scanOnPush=true
aws ecr get-login-password --region "$AWS_REGION" \
  | docker login --username AWS --password-stdin \
    "${ACCOUNT_ID}.dkr.ecr.${AWS_REGION}.amazonaws.com"
```

Build and push the image. The task definition below runs `linux/amd64`, so the platform must match here; for Fargate on ARM64 (Graviton), build `linux/arm64` with the `linux-arm64` binary and set `cpuArchitecture` to `ARM64` instead:

```bash theme={null}
docker build --platform=linux/amd64 \
  -t "${ACCOUNT_ID}.dkr.ecr.${AWS_REGION}.amazonaws.com/claude-gateway:<version>" .
docker push "${ACCOUNT_ID}.dkr.ecr.${AWS_REGION}.amazonaws.com/claude-gateway:<version>"
```

**7. Deploy**

> [tab] ECS Fargate
>
> Create the cluster and a log group for the gateway's stderr, which carries both its audit events and operational logs. Retention is a separate call, and without one CloudWatch keeps the logs forever; align the 90 days with your audit retention policy:
>
> ```bash theme={null}
> aws ecs create-cluster --cluster-name claude-gateway
> aws logs create-log-group --log-group-name /ecs/claude-gateway
> aws logs put-retention-policy --log-group-name /ecs/claude-gateway \
>   --retention-in-days 90
> ```
>
> Write the task definition with the secret ARNs from the Secrets Manager step:
>
> ```json claude-gateway-task.json theme={null}
> {
>   "family": "claude-gateway",
>   "networkMode": "awsvpc",
>   "requiresCompatibilities": ["FARGATE"],
>   "cpu": "1024",
>   "memory": "2048",
>   "runtimePlatform": { "cpuArchitecture": "X86_64", "operatingSystemFamily": "LINUX" },
>   "executionRoleArn": "arn:aws:iam::<account-id>:role/claude-gateway-execution",
>   "taskRoleArn": "arn:aws:iam::<account-id>:role/claude-gateway-task",
>   "containerDefinitions": [
>     {
>       "name": "gateway",
>       "image": "<account-id>.dkr.ecr.<region>.amazonaws.com/claude-gateway:<version>",
>       "portMappings": [{ "containerPort": 8080 }],
>       "secrets": [
>         { "name": "GATEWAY_JWT_SECRET",   "valueFrom": "<gateway-jwt-secret ARN>" },
>         { "name": "OIDC_CLIENT_SECRET",   "valueFrom": "<gateway-oidc-client-secret ARN>" },
>         { "name": "GATEWAY_POSTGRES_URL", "valueFrom": "<gateway-postgres-url ARN>" }
>       ],
>       "logConfiguration": {
>         "logDriver": "awslogs",
>         "options": {
>           "awslogs-group": "/ecs/claude-gateway",
>           "awslogs-region": "<region>",
>           "awslogs-stream-prefix": "gateway"
>         }
>       }
>     }
>   ]
> }
> ```
>
> Register it:
>
> ```bash theme={null}
> aws ecs register-task-definition --cli-input-json file://claude-gateway-task.json
> ```
>
> Put an internal ALB in front with a target group that health-checks the gateway. `--ip-address-type ipv4` matters: an internal dual-stack ALB publishes public-range AAAA records, which the `/login` private-network check rejects:
>
> ```bash theme={null}
> ALB_ARN="$(aws elbv2 create-load-balancer --name claude-gateway \
>   --scheme internal --type application --ip-address-type ipv4 \
>   --subnets $PRIVATE_SUBNETS --security-groups "$ALB_SG" \
>   --query 'LoadBalancers[0].LoadBalancerArn' --output text)"
>
> TG_ARN="$(aws elbv2 create-target-group --name claude-gateway \
>   --protocol HTTP --port 8080 --vpc-id "$VPC_ID" --target-type ip \
>   --health-check-path /readyz \
>   --query 'TargetGroups[0].TargetGroupArn' --output text)"
> ```
>
> Add the HTTPS listener. `--ssl-policy` pins a modern TLS floor, since omitting it falls back to the legacy `ELBSecurityPolicy-2016-08` default, which still accepts TLS 1.0/1.1.
>
> These commands also raise the ALB's idle timeout from 60 seconds to an hour, a margin above the gateway's [streaming keepalive](/docs/en/claude-apps-gateway-deploy#configure-your-load-balancer-or-ingress):
>
> ```bash theme={null}
> aws elbv2 create-listener --load-balancer-arn "$ALB_ARN" \
>   --protocol HTTPS --port 443 \
>   --ssl-policy ELBSecurityPolicy-TLS13-1-2-2021-06 \
>   --certificates CertificateArn=<your-acm-certificate-arn> \
>   --default-actions Type=forward,TargetGroupArn="$TG_ARN"
>
> aws elbv2 modify-load-balancer-attributes --load-balancer-arn "$ALB_ARN" \
>   --attributes Key=idle_timeout.timeout_seconds,Value=3600
> ```
>
> Create the service, with a deployment circuit breaker that rolls back a deployment whose tasks keep failing:
>
> ```bash theme={null}
> aws ecs create-service --cluster claude-gateway --service-name claude-gateway \
>   --task-definition claude-gateway --desired-count 1 --launch-type FARGATE \
>   --deployment-configuration "deploymentCircuitBreaker={enable=true,rollback=true}" \
>   --health-check-grace-period-seconds 60 \
>   --network-configuration "awsvpcConfiguration={subnets=[$(echo $PRIVATE_SUBNETS | tr ' ' ',')],securityGroups=[$GW_SG],assignPublicIp=DISABLED}" \
>   --load-balancers "targetGroupArn=$TG_ARN,containerName=gateway,containerPort=8080"
> ```
>
> To keep tasks passing the `GET /readyz` health check through a short database outage such as an RDS failover, set `store.readiness_grace_seconds` as described in [Outage behavior](/docs/en/claude-apps-gateway-deploy#outage-behavior).
>
> To keep Bedrock traffic off the public path, create a `bedrock-runtime` interface VPC endpoint and point the upstream's `base_url` field at it, as shown in the [Bedrock upstream reference](/docs/en/claude-apps-gateway-config#amazon-bedrock). The IdP still needs internet egress.
>
> Finish by giving developers a privately resolvable hostname: in a Route 53 private hosted zone, alias the gateway's internal DNS name to the ALB, and set `listen.public_url` to that hostname. The ALB's own `*.elb.amazonaws.com` name resolves to private addresses on an internal ALB, but it can't carry your ACM certificate, so use your own name.
>
> Update the OAuth client's authorized redirect URI to `<public_url>/oauth/callback` before the first sign-in. After changing `public_url`, rebuild and push the image under a new tag, register a new task definition revision, and redeploy.

> [tab] EKS
>
> This track needs `kubectl` and `eksctl` installed locally, and an existing EKS cluster with an IAM OIDC provider and the AWS Load Balancer Controller installed. The cluster must be on `$VPC_ID` so pods can reach the RDS private endpoint, and the `claude-gateway-db` security group must admit the cluster's pod or node security group in place of `$GW_SG`.
>
> On EKS the gateway gets its Bedrock credentials through IRSA rather than the ECS roles. IRSA needs a role whose trust policy federates on the cluster's OIDC provider, scoped to `system:serviceaccount:claude-gateway:gateway`. `eksctl create iamserviceaccount` creates that role, attaches the policies, and annotates the Kubernetes service account with the role ARN.
>
> Turn the two policy documents from the IAM step into managed policies, then create the role:
>
> ```bash theme={null}
> BEDROCK_POLICY_ARN="$(aws iam create-policy --policy-name claude-gateway-bedrock-invoke \
>   --policy-document file://bedrock-invoke.json --query Policy.Arn --output text)"
> SECRETS_POLICY_ARN="$(aws iam create-policy --policy-name claude-gateway-secrets-read \
>   --policy-document file://secrets-read.json --query Policy.Arn --output text)"
>
> kubectl create namespace claude-gateway
> eksctl create iamserviceaccount --cluster <your-cluster> --region "$AWS_REGION" \
>   --namespace claude-gateway --name gateway --role-name claude-gateway \
>   --attach-policy-arn "$BEDROCK_POLICY_ARN" \
>   --attach-policy-arn "$SECRETS_POLICY_ARN" \
>   --approve
> ```
>
> The secrets policy is needed only when the pods read Secrets Manager themselves, as the Secrets Store CSI driver's AWS provider does using the mounting pod's service account; drop it if you create the Kubernetes Secrets another way. The provider needs both of the policy's actions: it calls `DescribeSecret` when it reconciles rotated secrets, so a `GetSecretValue`-only grant mounts on the first deploy but stops picking up rotations.
>
> Deploy the gateway as a standard Deployment plus a Service and an Ingress, as described in [Kubernetes deployment](/docs/en/claude-apps-gateway-deploy#kubernetes), with:
>
> * `serviceAccountName: gateway`
> * `gateway.yaml` mounted from a ConfigMap and the secrets mounted at `/secrets`
> * the readiness probe pointed at `GET /readyz`
>
> For the front end, an Ingress managed by the AWS Load Balancer Controller provisions the internal ALB. Annotate it with:
>
> * `alb.ingress.kubernetes.io/scheme: internal` and `alb.ingress.kubernetes.io/target-type: ip`
> * `alb.ingress.kubernetes.io/ip-address-type: ipv4`, so no public-range AAAA records are published for the `/login` [private-network check](/docs/en/claude-apps-gateway#prerequisites) to reject
> * `alb.ingress.kubernetes.io/inbound-cidrs: <your-corporate-cidr>`, so the controller-managed frontend security group admits only your corporate network in place of its `0.0.0.0/0` default
> * `alb.ingress.kubernetes.io/certificate-arn` with the ACM certificate
> * `alb.ingress.kubernetes.io/ssl-policy: ELBSecurityPolicy-TLS13-1-2-2021-06`, so the listener doesn't fall back to the legacy default policy that accepts TLS 1.0 and 1.1
> * `alb.ingress.kubernetes.io/load-balancer-attributes: idle_timeout.timeout_seconds=3600`, a margin above the gateway's [streaming keepalive](/docs/en/claude-apps-gateway-deploy#configure-your-load-balancer-or-ingress)
>
> With IRSA, the AWS SDK exchanges a projected service-account token with AWS STS. You can therefore block the EC2 instance metadata service at `169.254.169.254` for gateway pods with an egress NetworkPolicy.

**8. Push the gateway URL to developer machines**

The gateway is now running, but developers can't reach it from `/login` until the gateway URL is on their machines. Deploy the full [managed settings snippet](/docs/en/claude-apps-gateway#set-the-gateway-url), with `forceLoginMethod`, `forceLoginGatewayUrl`, and the `parentSettingsBehavior: "merge"` opt-in, to each device via MDM.

## Terraform reference

The companion bundle at [`examples/gateway/aws`](https://github.com/anthropics/claude-code/tree/main/examples/gateway/aws) packages this page as code:

* **`setup.sh`** scripts the [provisioning steps](#deploy-the-gateway) for the ECS Fargate track.
* **`gateway.yaml.example`** is the configuration template from the gateway.yaml step, with the optional keys included commented out. Copy it to `gateway.yaml` and replace every `REPLACE_ME` before building.
* **`Dockerfile`** builds the runtime image from the prebuilt `linux-x64` binary and copies in your filled-in `gateway.yaml` and the AWS RDS certificate bundle. The config file contains no secret values, since every credential resolves at boot through `${VAR}` expansion. A config edit therefore means a rebuild under a new tag; `setup.sh` automates this by tagging images with a hash of the file.
* **`terraform/`** provisions the same ECS Fargate scope declaratively. Run a targeted apply for the ECR repository, build and push the image, then run the full apply. The bundle's `terraform/README.md` covers the variables, remote state, and teardown.

When `setup.sh` finishes, it prints the manual steps that remain. It also needs your input at these points:

* **Before the first deploy**: store the Okta OIDC client secret in Secrets Manager and create the ACM certificate. If either is missing, the script skips the ECS/ALB deploy, names the missing inputs, and prints the `create-secret` command. Create both and re-run.
* **Before you re-run it on a deployed service**: set the `DESIRED_COUNT` variable to the service's task count, or the count resets to 1.
* **After an AWS CA rotation**: delete the RDS certificate bundle from the build context and rebuild under a new tag. The script downloads the file only when it's missing.

Like this page, the bundle is a working example for customer-managed infrastructure rather than a supported production deployment; review and adapt it to your own environment before relying on it.

## Troubleshooting

For gateway boot and login errors, see the platform-agnostic [troubleshooting tables](/docs/en/claude-apps-gateway-deploy#troubleshooting). The entries below are specific to AWS.

| Symptom | Cause | Fix |
| - | - | - |
| CLI `/login`: `Gateway hosts must be on your organization's private network; <host> resolves to the public (or unrecognized) address <ip>` | The gateway name resolves to at least one public address. A dual-stack internal ALB publishes public-range AAAA records, and the [private-network check](/docs/en/claude-apps-gateway#prerequisites) requires every resolved address to be private | Create the ALB with `--ip-address-type ipv4`, or serve a separate internal-only DNS name with no public AAAA record |
| Every Bedrock request returns 502; log shows `Could not load credentials from any providers` | The task runs on the ECS EC2 launch type without a task role, or the pod runs on an EKS node without IRSA. Credentials then come from instance metadata, which IMDSv2's default hop limit of 1 stops inside a container. This doesn't affect the tracks on this page, because Fargate task roles and IRSA don't use instance metadata. | Prefer task roles and IRSA. Where instance credentials are unavoidable, raise the hop limit with `aws ec2 modify-instance-metadata-options --instance-id <id> --http-put-response-hop-limit 2`; the platform-agnostic [inference errors table](/docs/en/claude-apps-gateway-deploy#inference-and-telemetry-errors) covers the tradeoffs |
| Bedrock requests return `403 AccessDeniedException` | The account hasn't submitted Anthropic's one-time use case form, the automatic AWS Marketplace subscription that starts on the account's first invoke hasn't finished yet, or the task role's policy is missing the inference-profile or foundation-model ARNs | Submit the use case form from the Bedrock console's Model catalog; if it was just submitted or this is the account's first invoke, retry after a few minutes. Grant `bedrock:InvokeModel` and `bedrock:InvokeModelWithResponseStream` on both ARN families. |
| Developers see `model <id> is not available on bedrock`, and the gateway log shows `runs only through an inference profile here`. Before gateway v2.1.295, the log shows AWS's refusal, which contains `with on-demand throughput` | The gateway sent a bare foundation-model ID, which the region doesn't serve on demand | Under [`models:`](/docs/en/claude-apps-gateway-config#models), map the model to the cross-region inference profile ID for the upstream's geography, such as an `eu.` ID in an EU region |
| ECS task stops with `ResourceInitializationError` before the gateway logs anything | The execution role can't read the Secrets Manager secrets, or the private subnets have no path to Secrets Manager or ECR | Grant `secretsmanager:GetSecretValue` on the three `gateway-` secrets' ARNs to the execution role, and provide egress via the NAT gateway, or, without one, interface endpoints for Secrets Manager, ECR, and CloudWatch Logs, which the `awslogs` driver needs at the same stage, plus an S3 gateway endpoint |
| Gateway boot exits with a Postgres connection-timeout error | The database security group doesn't admit the gateway's security group on 5432, or the service runs outside the database's VPC | Allow 5432 from the gateway's security group on the database's, and run the service in the same VPC as the DB subnet group |
| Gateway boot exits with a Postgres TLS certificate verification error | The connection string sets `sslmode=verify-full` but the image doesn't trust the RDS CA bundle: the bundle wasn't copied into the image, or `NODE_EXTRA_CA_CERTS` doesn't point at it | Add the build step's two Dockerfile lines that copy the bundle and set `NODE_EXTRA_CA_CERTS`, then rebuild, push under a new tag, and redeploy |
| Streaming responses drop mid-stream after a quiet period | On a Bedrock or Claude Platform on AWS upstream, a gateway older than v2.1.229 sends nothing while the upstream is quiet, for example during extended thinking. By default, the ALB closes a connection after 60 idle seconds. | Update the gateway to v2.1.229 or later, or set the `idle_timeout.timeout_seconds` attribute to `3600`, via `modify-load-balancer-attributes` or the `load-balancer-attributes` Ingress annotation on EKS |

## Telemetry

The gateway gives you per-developer usage metrics without any per-machine OTEL configuration. Claude Code emits OpenTelemetry (OTLP) metrics, logs, and opt-in traces; [Monitoring usage](/docs/en/monitoring-usage) covers everything the CLI reports. In sessions signed in through `/login`, the CLI [stamps each export](/docs/en/monitoring-usage#standard-attributes) with the authenticated IdP identity attributes `user.id`, `user.email`, and `user.groups`, so usage rolls up per developer.

The gateway itself is an authenticated OTLP relay. Set [`telemetry.forward_to`](/docs/en/claude-apps-gateway-config#telemetry) together with `listen.public_url`, and it pushes the OTEL exporter settings to connected clients and forwards their OTLP traffic verbatim to each destination you list. By default, a destination receives metrics only. To send logs and traces too, see the [`telemetry` reference](/docs/en/claude-apps-gateway-config#telemetry). The gateway doesn't buffer, aggregate, or store telemetry, so where the data lands is entirely the collector's exporter configuration.

> [!NOTE]
>
> Client telemetry is off by default. Configuring `telemetry.forward_to` turns it on for connected developers, and each interactive client shows a [security approval dialog](/docs/en/claude-apps-gateway-config#what-goes-in-cli) for the pushed settings.

### Client metrics, logs, and traces

Point `telemetry.forward_to` at an OpenTelemetry collector, such as the [AWS Distro for OpenTelemetry (ADOT) collector](https://aws-otel.github.io/), and export from there to Amazon CloudWatch, Amazon Managed Service for Prometheus, or any OTLP backend.

Run the collector as its own internal service reachable over `https://`; the [`telemetry` reference](/docs/en/claude-apps-gateway-config#telemetry) covers the loopback exception and `CLAUDE_GATEWAY_ALLOW_LOOPBACK`.

### Gateway logs

The gateway writes its audit events and operational logs to stderr. Getting them into CloudWatch differs by track:

* **ECS Fargate**: the `awslogs` driver delivers them to the `/ecs/claude-gateway` log group.
* **EKS**: install the Amazon CloudWatch Observability add-on with container log capture enabled, or a Fluent Bit DaemonSet. Pod logs don't reach CloudWatch by default, so the audit trail is lost until you do.

## Cost attribution

The gateway signs every Bedrock request with its own principal, the ECS task role or EKS IRSA role, so by default AWS sees all of that spend under one IAM principal. There are two ways to split it in AWS's own billing data, and they combine.

### Per developer with `assume_role`

Create a second IAM role that holds the Bedrock permissions and trusts the gateway's principal, grant that principal `sts:AssumeRole` on it, and set [`assume_role`](/docs/en/claude-apps-gateway-config#per-developer-aws-cost-attribution) with `session_name: email` on the Bedrock upstream. The gateway then assumes that role once per developer per hour with the session name set to their email and signs their requests with the result. Requires a gateway running Claude Code v2.1.281 or later. The role can also be in another AWS account: see [Bedrock in another AWS account](/docs/en/claude-apps-gateway-config#bedrock-in-another-aws-account). In Terraform, next to the task role in the [Terraform bundle](#terraform-reference):

```hcl theme={null}
resource "aws_iam_role" "bedrock_user" {
  name = "claude-gateway-bedrock-user"
  assume_role_policy = jsonencode({
    Version = "2012-10-17"
    Statement = [{ Effect = "Allow", Action = "sts:AssumeRole", Principal = { AWS = aws_iam_role.task.arn } }]
  })
}
resource "aws_iam_role_policy" "bedrock_user_invoke" {   # same Bedrock policy as the task role's
  role   = aws_iam_role.bedrock_user.id
  policy = aws_iam_role_policy.bedrock_invoke.policy
}
resource "aws_iam_role_policy" "task_assume_bedrock_user" {
  role   = aws_iam_role.task.id
  policy = jsonencode({
    Version = "2012-10-17"
    Statement = [{ Effect = "Allow", Action = "sts:AssumeRole", Resource = aws_iam_role.bedrock_user.arn }]
  })
}
```

With `assume_role` set the gateway signs every Bedrock call, the free `CountTokens` call for spend metering included, with the assumed role's credentials, so the gateway's principal needs a Bedrock policy of its own only for an upstream without `assume_role`.

Because the gateway calls STS at request time, the private subnets need a path to `sts.<region>.amazonaws.com`. The NAT gateway from the prerequisites provides one, and so does an STS interface VPC endpoint that answers for that hostname. Each active developer costs one STS call per hour per gateway replica.

Each developer's requests reach AWS as the principal `arn:aws:sts::<account>:assumed-role/<role>/<email>`. To see spend per principal, use a billing export that includes IAM principal data; AWS's [IAM principal cost allocation](https://docs.aws.amazon.com/awsaccountbilling/latest/aboutv2/iam-principal-cost-allocation.html) page covers how to enable it and which billing tools show it.

### Per team with application inference profiles

To split Bedrock spend by team, start with these steps in AWS:

1. Create one Bedrock [application inference profile](https://docs.aws.amazon.com/bedrock/latest/userguide/inference-profiles-create.html) per team and model.
2. Tag each profile with the team, and activate that tag as a cost allocation tag.
3. Allow the role that signs this upstream's Bedrock requests to invoke the `application-inference-profile/*` ARNs. That role is the gateway's principal, or with `assume_role` the role it assumes.

Then give each team its own model id under [`models`](/docs/en/claude-apps-gateway-config#models) in `gateway.yaml`, and pin each IdP group to its team's ids under [`managed`](/docs/en/claude-apps-gateway-config#managed):

```yaml theme={null}
models:
  # Include the served model's id, such as claude-opus-4-8, in each id so the gateway's spend meter can price it.
  - id: platform-claude-opus-4-8
    upstream_model:
      bedrock: arn:aws:bedrock:us-east-1:123456789012:application-inference-profile/abc123
  - id: data-claude-opus-4-8
    upstream_model:
      bedrock: arn:aws:bedrock:us-east-1:123456789012:application-inference-profile/def456
managed:
  policies:
    - match: {groups: [team-platform]}
      cli: {availableModels: [platform-claude-opus-4-8], enforceAvailableModels: true}
    - match: {groups: [team-data]}
      cli: {availableModels: [data-claude-opus-4-8], enforceAvailableModels: true}
    - match: {}
      cli: {availableModels: [claude-opus-4-8, claude-sonnet-4-6], enforceAvailableModels: true}
```

Tell developers in a pinned team to start Claude Code with `--model platform-claude-opus-4-8`, using their team's id, because a session started without it runs the default model, which the gateway refuses for them.

The gateway enforces `availableModels` on every request, and AWS billing groups the spend by the tag you activated.

> [!WARNING]
>
> Without the `match: {}` catch-all, a developer who matches no policy gets every model in the catalog and can bill either team's profile.

See [How requests are priced](/docs/en/claude-apps-gateway-spend-limits#how-requests-are-priced) for how the gateway's own spend meter prices these ids.

#### Let a developer choose which team to bill

To let a developer who works for two teams choose which team each session bills, give that pair of teams an IdP group and a policy of its own.

**1. Add a group for the pair**

In your IdP, add the developer to a new group, such as `team-platform-and-data`. If they're already signed in, have them run `/login` again, or wait for the next [silent refresh](/docs/en/claude-apps-gateway-config#managed), so the gateway sees the new group.

**2. List its policy first**

Put the group's policy above the single-team policies and allow both teams' ids in it. Copy in any other settings the two team policies set.

```yaml theme={null}
managed:
  policies:
    - match: {groups: [team-platform-and-data]}
      cli: {availableModels: [platform-claude-opus-4-8, data-claude-opus-4-8], enforceAvailableModels: true}
    - match: {groups: [team-platform]}
      cli: {availableModels: [platform-claude-opus-4-8], enforceAvailableModels: true}
    - match: {groups: [team-data]}
      cli: {availableModels: [data-claude-opus-4-8], enforceAvailableModels: true}
    - match: {}
      cli: {availableModels: [claude-opus-4-8, claude-sonnet-4-6], enforceAvailableModels: true}
```

**3. Start each session on a team's id**

Have the developer pass the id of the team the work is for, such as `claude --model data-claude-opus-4-8`.

By default, the gateway applies the [first policy that matches](/docs/en/claude-apps-gateway-config#managed), so a developer in only the two team groups gets the `team-platform` policy. Their sessions on the data team's id fail with `is not in your role's availableModels allowlist`, naming Claude Code's default model and not the id they typed. If you list both team groups in one policy's `groups` instead, everyone in either team can bill either team's profile.

In the gateway's own [spend limits](/docs/en/claude-apps-gateway-spend-limits#set-a-cap), the developer has one total and one cap per period, by default the lowest of their groups' caps, whichever id a session uses. To keep one team's lower cap from stopping work for the other, set a per-user cap for the developer.

## Next steps

* [Configuration reference](/docs/en/claude-apps-gateway-config): every `gateway.yaml` option, including `managed.policies` and `telemetry`
* [Deployment and operations](/docs/en/claude-apps-gateway-deploy): IdP setup, health checks, JWT secret rotation, upgrades, and the security model
* [Load-test mode](/docs/en/claude-apps-gateway-config#load_test_mode): load testing a gateway without calling a model provider
* [Claude apps gateway overview](/docs/en/claude-apps-gateway): quickstart and connecting developers
* [AWS samples for Claude apps gateway](https://github.com/aws-samples/anthropic-on-aws/tree/main/claude-apps-gateway): AWS-maintained deployment samples covering a range of customer environments