# Deploy Claude apps gateway on Google Cloud
Source: https://code.claude.com/docs/en/claude-apps-gateway-on-gcp

A worked example of running Claude apps gateway on Google Cloud: Cloud Run or GKE, Cloud SQL for PostgreSQL, Secret Manager, and service-account auth to Google Cloud's Agent Platform.

> [!NOTE]
>
> This page walks through one way to run Claude apps gateway on Google Cloud. The configuration is a working example for customer-managed infrastructure rather than a supported production deployment; use it to see how the pieces fit together before adapting it to your own environment. For the platform-agnostic requirements, see the [deployment guide](/docs/en/claude-apps-gateway-deploy).

This example provisions Claude apps gateway on Google Cloud with Google Cloud's Agent Platform as the model upstream, using either Cloud Run or GKE for compute. Google Workspace is the example identity provider (IdP), but any OpenID Connect (OIDC) compliant IdP works; only the `oidc` block changes. See [Identity provider setup](/docs/en/claude-apps-gateway-deploy#identity-provider-setup) for per-IdP details.

## What you'll build

This diagram shows how the parts of the example deployment connect:

![Diagram of Claude apps gateway on Google Cloud: Claude Code clients connect over HTTPS to the gateway (Cloud Run or GKE), which runs inside a VPC alongside a private-IP Cloud SQL database for session state. The gateway signs users in via OIDC against Google Workspace, reads config and secrets from Secret Manager, forwards model requests to Google Cloud's Agent Platform, and pulls its image from Artifact Registry at deploy.](https://mintcdn.com/claude-code/gL7ZNMqlDOLl_1GR/images/claude-gateway-gcp-architecture.svg?fit=max\&auto=format\&n=gL7ZNMqlDOLl_1GR\&q=85\&s=19b535b03213823ecdc5c446dba8e573)

The deployment has these parts:

* **Cloud Run** service or **GKE** Deployment running the gateway container
* **Artifact Registry** repository for the gateway image
* **Cloud SQL for PostgreSQL** instance, private IP only, for the gateway's [store](/docs/en/claude-apps-gateway-config#store)
* **Secret Manager** secrets for `gateway.yaml`, the JWT signing key, the OIDC client secret, and the Postgres URL
* **Service account** with `roles/aiplatform.user`, attached directly on Cloud Run or bound via Workload Identity on GKE
* **HTTPS front end** that you provide: an internal Application Load Balancer in front of Cloud Run, which this walkthrough configures the gateway for but doesn't create, or an internal **GKE Ingress** of class `gce-internal` on GKE

## Prerequisites

Have these in place before you start:

* A GCP project with billing enabled, and permission to create the [example's resources](#what-you’ll-build)
* The `gcloud` CLI, authenticated with `gcloud auth login`, and Docker installed locally
* For the GKE track: `kubectl`, and a GKE cluster on the VPC created in the walkthrough below
* Access to the Claude models you need in Model Garden
* A Google Workspace OAuth 2.0 web-application client with redirect URI `https://<gateway-host>/oauth/callback`; see [Identity provider setup](/docs/en/claude-apps-gateway-deploy#identity-provider-setup)
* A TLS hostname for the gateway, typically an internal DNS name pointing at the load balancer

Set the project and region once:

```bash theme={null}
export PROJECT_ID=<your-project>
export REGION=us-east5
gcloud config set project "$PROJECT_ID"
```

## Deploy the gateway

The steps below provision the full deployment with `gcloud` commands.

**1. Enable APIs**

Enable the service APIs the walkthrough uses:

```bash theme={null}
gcloud services enable \
  aiplatform.googleapis.com \
  artifactregistry.googleapis.com \
  sqladmin.googleapis.com \
  secretmanager.googleapis.com \
  iamcredentials.googleapis.com \
  iam.googleapis.com \
  compute.googleapis.com \
  servicenetworking.googleapis.com \
  run.googleapis.com \
  container.googleapis.com
```

**2. Create the service account and grant IAM**

Create a dedicated service account for the gateway, with permission to call Google Cloud's Agent Platform:

```bash theme={null}
gcloud iam service-accounts create claude-gateway --display-name="Claude apps gateway"
SA="claude-gateway@${PROJECT_ID}.iam.gserviceaccount.com"

gcloud projects add-iam-policy-binding "$PROJECT_ID" \
  --member="serviceAccount:${SA}" --role="roles/aiplatform.user" --condition=None
```

Then enable the Claude models for the project in Model Garden.

**3. Build and push the image to Artifact Registry**

Build the image per the [container image requirements](/docs/en/claude-apps-gateway-deploy#container-image), using the `linux-x64` glibc binary, and push it:

```bash theme={null}
gcloud artifacts repositories create claude-gateway \
  --repository-format=docker --location="$REGION"
gcloud auth configure-docker "${REGION}-docker.pkg.dev" --quiet

# Cloud Run requires linux/amd64. --provenance=false avoids a buildx OCI
# image index that Cloud Run rejects.
docker build --platform=linux/amd64 --provenance=false \
  -t "${REGION}-docker.pkg.dev/${PROJECT_ID}/claude-gateway/gateway:<version>" .
docker push "${REGION}-docker.pkg.dev/${PROJECT_ID}/claude-gateway/gateway:<version>"
```

**4. Provision Cloud SQL for PostgreSQL**

Create the instance on a VPC via Private Services Access so it has no public IP:

```bash theme={null}
VPC=cc-gateway-vpc
gcloud compute networks create "$VPC" --subnet-mode=custom
gcloud compute networks subnets create cc-gateway-subnet \
  --network="$VPC" --region="$REGION" --range=10.0.0.0/24

# Private Services Access: one-time per VPC
gcloud compute addresses create "google-managed-services-${VPC}" \
  --global --purpose=VPC_PEERING --prefix-length=16 --network="$VPC"
gcloud services vpc-peerings connect \
  --service=servicenetworking.googleapis.com \
  --ranges="google-managed-services-${VPC}" --network="$VPC"

gcloud sql instances create claude-gateway-db \
  --database-version=POSTGRES_16 --edition=enterprise --tier=db-g1-small --region="$REGION" \
  --network="projects/${PROJECT_ID}/global/networks/${VPC}" --no-assign-ip
gcloud sql databases create claude_gateway --instance=claude-gateway-db
PGPASS="$(openssl rand -hex 24)"
gcloud sql users create gateway --instance=claude-gateway-db --password="$PGPASS"

PRIVATE_IP="$(gcloud sql instances describe claude-gateway-db \
  --format='value(ipAddresses[0].ipAddress)')"
GATEWAY_POSTGRES_URL="postgres://gateway:${PGPASS}@${PRIVATE_IP}:5432/claude_gateway?sslmode=require"
```

The Cloud Run or GKE runtime must be on, or routed into, this VPC.

**5. Write gateway.yaml**

The `upstreams` block points at Google Cloud's Agent Platform with `auth: {}`, so the gateway authenticates via Application Default Credentials from the runtime service account. Set the upstream's `region` field to `global`, or to a region that offers each model your developers use. See the [configuration reference](/docs/en/claude-apps-gateway-config#google-cloud-agent-platform) for field details.

Two `listen` fields describe what fronts the gateway:

* `public_url`: the external `https://` origin, required for any non-loopback bind; see the [`listen` reference](/docs/en/claude-apps-gateway-config#listen). The gateway builds the IdP `redirect_uri` and its discovery document only from this value, never from `X-Forwarded-*` headers.
* `trusted_proxies`: the front end's source ranges, plus its own IP address if it's a load balancer or an Ingress. The gateway honors `X-Forwarded-For` only when the TCP peer is in this list, then walks the chain past trusted hops to find the developer's IP. Audit events and per-IP sign-in rate limits use that IP.

For a load balancer or an Ingress, [reserve an internal IP address](https://docs.cloud.google.com/vpc/docs/reserve-static-internal-ip-address) and create the front end with it. An external GKE Ingress of class `gce` provisions a public forwarding-rule address, which the `/login` [private-network check](/docs/en/claude-apps-gateway#prerequisites) rejects.

Add the addresses for your front end to `trusted_proxies`:

| Front end | Add to `trusted_proxies` |
| - | - |
| Cloud Run reached directly, no load balancer | `169.254.0.0/16` |
| Internal Application Load Balancer in front of Cloud Run | `169.254.0.0/16`, your proxy-only subnet's CIDR, and the load balancer's IP address |
| GKE internal Ingress, class `gce-internal` | Your proxy-only subnet's CIDR and the Ingress's IP address |

The example below uses the internal-load-balancer-in-front-of-Cloud-Run values.

```yaml gateway.yaml theme={null}
listen:
  host: 0.0.0.0
  port: 8080
  public_url: https://claude-gateway.internal.example.com
  trusted_proxies: [169.254.0.0/16, <your-proxy-only-subnet-cidr>, <your-load-balancer-ip>]

oidc:
  issuer: https://accounts.google.com
  client_id: <your-oauth-client-id>
  client_secret: ${OIDC_CLIENT_SECRET}           # GKE: ${file:/secrets/oidc-client-secret}
  allowed_email_domains: [example.com]
  # Google ignores offline_access; these yield refresh tokens:
  scopes: [openid, profile, email]
  extra_auth_params: { access_type: offline, prompt: consent }

session:
  jwt_secret: ${GATEWAY_JWT_SECRET}              # GKE: ${file:/secrets/jwt-secret}

store:
  postgres_url: ${GATEWAY_POSTGRES_URL}          # GKE: ${file:/secrets/postgres-url}
  # readiness_grace_seconds: 300                 # keep passing the readiness probe
                                                 # through a Cloud SQL failover

upstreams:
  - provider: vertex
    region: <your-region>                        # one that offers your models, or global
    project_id: <your-project>
    auth: {}                                     # ADC via the runtime service account
```

> [!NOTE]
>
> Google id_tokens carry no `groups` claim. To use group-based policies in [`managed.policies`](/docs/en/claude-apps-gateway-config#managed) with Google Workspace as the IdP, configure [`oidc.google_groups`](/docs/en/claude-apps-gateway-config#oidc), which looks up each user's groups through the Admin SDK Directory API using a service account with domain-wide delegation. Without it, match on `email_domain` instead.

**6. Store secrets in Secret Manager**

Create four secrets and grant `roles/secretmanager.secretAccessor` to the `claude-gateway` service account:

| Secret | Source |
| - | - |
| `gateway-jwt-secret` | `openssl rand -base64 32` |
| `gateway-oidc-client-secret` | Google Cloud Console → OAuth client |
| `gateway-postgres-url` | `$GATEWAY_POSTGRES_URL` from the Cloud SQL step |
| `gateway-config` | the full `gateway.yaml` from the previous step |

How the secrets reach the container differs by track:

* On GKE they mount as files via the Secret Manager CSI driver, and `gateway.yaml` references `${file:/secrets/...}`.
* On Cloud Run, which can't mount multiple secrets into one directory, `gateway.yaml` mounts as a file and the other three inject as environment variables, so `gateway.yaml` references `${GATEWAY_JWT_SECRET}`, `${OIDC_CLIENT_SECRET}`, and `${GATEWAY_POSTGRES_URL}` instead.

**7. Deploy**

> [tab] Cloud Run
>
> The command below deploys the service with internal-only ingress.
>
> ```bash theme={null}
> gcloud run deploy claude-gateway \
>   --image="${REGION}-docker.pkg.dev/${PROJECT_ID}/claude-gateway/gateway:<version>" \
>   --region="$REGION" \
>   --service-account="claude-gateway@${PROJECT_ID}.iam.gserviceaccount.com" \
>   --min-instances=1 \
>   --max-instances=8 \
>   --timeout=3600 \
>   --ingress=internal \
>   --network="$VPC" --subnet=cc-gateway-subnet --vpc-egress=private-ranges-only \
>   --set-secrets=/etc/claude/gateway.yaml=gateway-config:latest,GATEWAY_JWT_SECRET=gateway-jwt-secret:latest,OIDC_CLIENT_SECRET=gateway-oidc-client-secret:latest,GATEWAY_POSTGRES_URL=gateway-postgres-url:latest \
>   --no-invoker-iam-check
> ```
>
> Direct VPC egress, via `--network`, `--subnet`, and `--vpc-egress=private-ranges-only`, lets the service reach the Cloud SQL private IP directly. Public egress to Google Cloud's Agent Platform endpoints and `accounts.google.com` goes directly to the internet rather than through the VPC, so no Cloud NAT is needed.
>
> > [!NOTE]
> >
> > Each instance holds up to [`store.max_connections`](/docs/en/claude-apps-gateway-config#store) Postgres connections, five by default. Use [Size the connection pool](/docs/en/claude-apps-gateway-deploy#size-the-connection-pool) to check `--max-instances=8` against the connections your database has left for the gateway, and include the extra instances a rolling update starts.
>
> Cloud Run's invoker IAM check has to allow unauthenticated requests, because the gateway runs its own OIDC and its clients don't send a GCP token. The gateway's OIDC sign-in authenticates the request once it reaches the container, with `allowed_email_domains` gating which domains may sign in.
>
> Two flags admit unauthenticated requests:
>
> * `--no-invoker-iam-check`: disables the check with no `allUsers` binding to manage, and works under Domain Restricted Sharing
> * `--allow-unauthenticated`: grants `allUsers` the `run.invoker` role; use it if your organization doesn't allow `--no-invoker-iam-check`
>
> With either flag, keep `--ingress` set to limit the service to your corporate network.
>
> By default the Cloud Run `*.run.app` URL resolves to a public address, which the `/login` [private-network check](/docs/en/claude-apps-gateway#prerequisites) rejects. Two topologies give developers a privately resolvable hostname, and Cloud Run provisions neither for you:
>
> * **Internal Application Load Balancer**, the topology this page's `gateway.yaml` assumes: provision an internal Application Load Balancer in front of the service with an internal DNS name and certificate, and set `listen.public_url` to that hostname. The `internal` ingress setting already admits traffic from internal Application Load Balancers; `internal-and-cloud-load-balancing` additionally admits external Application Load Balancers, whose public addresses the `/login` private-network check rejects, so no topology on this page needs it.
> * **Internal-only ingress with no load balancer**: keep the deploy command as is and leave `listen.public_url` as the `*.run.app` URL, the default in the [reference assets](#terraform-reference) below. For `*.run.app` to resolve privately, your network team must already operate a Private Service Connect endpoint for Google APIs, a Cloud DNS private zone resolving `*.run.app` to it, and on-premises routing to that endpoint.
>
> Google's [private networking guide for Cloud Run](https://cloud.google.com/run/docs/securing/private-networking) covers the infrastructure both options need. Verify sign-in once the gateway is serving on a private hostname; until then, confirm the container booted from its logs in Cloud Run.
>
> Update the OAuth client's authorized redirect URI to `<public_url>/oauth/callback` before the first sign-in. Redeploy after changing `public_url`, because the gateway builds its public origin only from that setting and ignores `X-Forwarded-Host` and `X-Forwarded-Proto`. `X-Forwarded-For` is honored for client IPs only when `listen.trusted_proxies` is set.

> [tab] GKE
>
> The cluster must be on the `$VPC` created in the Cloud SQL step so pods can reach the database's private IP; VPC peering alone doesn't work, because Cloud SQL private IP is itself a peered network and peering is non-transitive. To create a new cluster on that VPC, pass `--network="$VPC" --subnetwork=cc-gateway-subnet` to `gcloud container clusters create`.
>
> Enable Workload Identity on the cluster and its node pools, then bind the Google service account to the Kubernetes service account so pods inherit its credentials:
>
> ```bash theme={null}
> gcloud container clusters update <cluster> --region="$REGION" \
>   --workload-pool="${PROJECT_ID}.svc.id.goog"
> # On a Standard cluster, existing node pools also need GKE_METADATA;
> # Autopilot enables this by default.
> gcloud container node-pools update <pool> --cluster=<cluster> \
>   --region="$REGION" --workload-metadata=GKE_METADATA
>
> kubectl create namespace claude-gateway
> kubectl create serviceaccount gateway -n claude-gateway
>
> gcloud iam service-accounts add-iam-policy-binding \
>   "claude-gateway@${PROJECT_ID}.iam.gserviceaccount.com" \
>   --role roles/iam.workloadIdentityUser \
>   --member "serviceAccount:${PROJECT_ID}.svc.id.goog[claude-gateway/gateway]"
>
> kubectl annotate serviceaccount gateway -n claude-gateway \
>   iam.gke.io/gcp-service-account="claude-gateway@${PROJECT_ID}.iam.gserviceaccount.com"
> ```
>
> An internal Ingress needs a proxy-only subnet in `$REGION` on the VPC, and a firewall rule that allows traffic from that subnet to port `8080` on the gateway pods. Create both as Google's [internal Ingress guide](https://cloud.google.com/kubernetes-engine/docs/how-to/internal-load-balance-ingress) describes.
>
> Deploy the gateway as a standard Deployment plus a Service and an internal Ingress, class `gce-internal`, as described in [Kubernetes deployment](/docs/en/claude-apps-gateway-deploy#kubernetes), with:
>
> * `serviceAccountName: gateway`
> * the Secret Manager CSI driver mounting secrets at `/secrets`
> * the readiness probe pointed at `GET /readyz`
>
> Attach a BackendConfig with a raised `timeoutSec` to the gateway Service: the load balancer backend service behind GKE Ingress defaults to a 30-second timeout, which cuts off long streaming responses.
>
> Don't apply an egress NetworkPolicy that blocks `169.254.169.254` on a Workload Identity cluster; the pod must reach the metadata server for credentials.
>
> The gateway logs a boot warning that the metadata endpoint is reachable and suggests applying an egress NetworkPolicy. Under Workload Identity that warning is expected, because the pod needs the endpoint.

**8. Push the gateway URL to developer machines**

The gateway is now running, but developers can't reach it from `/login` until the gateway URL is on their machines. Deploy the full [managed settings snippet](/docs/en/claude-apps-gateway#set-the-gateway-url), with `forceLoginMethod`, `forceLoginGatewayUrl`, and the `parentSettingsBehavior: "merge"` opt-in, to each device via MDM.

## Terraform reference

The [reference deployment assets](https://github.com/anthropics/claude-code/tree/main/examples/gateway/gcp) automate the Cloud Run track on this page; the config and image assets apply to both tracks:

* `setup.sh`: an idempotent `gcloud` provisioner that walks the full Cloud Run path, from enabling APIs through the first deploy
* `terraform/`: the same deployment as infrastructure-as-code, for a greenfield deploy: a targeted apply to create the Artifact Registry repo, then build and push the image, then a full apply
* `gateway.yaml.example` and a `Dockerfile` for the distroless runtime image

Like the deploy command on this page, the assets default Cloud Run ingress to `internal` and don't create a load balancer. Unlike that command, they default to an `allUsers` `run.invoker` grant rather than `--no-invoker-iam-check`.

The assets are provided as working examples, not as a supported production artifact; review and adapt them to your environment.

## Troubleshooting

For gateway boot and login errors, see the platform-agnostic [troubleshooting tables](/docs/en/claude-apps-gateway-deploy#troubleshooting). The entries below are specific to Google Cloud.

| Symptom | Cause | Fix |
| - | - | - |
| Cloud Run returns `403 Forbidden` before reaching the container | The invoker IAM check is still enabled | Deploy with `--no-invoker-iam-check`, or grant `allUsers` the `run.invoker` role with `--allow-unauthenticated` |
| `--no-invoker-iam-check` rejected with `invoker_iam_disabled is not currently available` | Blocked by `constraints/run.managed.requireInvokerIam` | Use `--allow-unauthenticated`. If Domain Restricted Sharing via `constraints/iam.allowedPolicyMemberDomains` blocks that too, use the GKE track, which exposes the gateway at the network layer with no `allUsers` binding. |
| `Container manifest type … must support amd64/linux` at deploy | Image was built on a non-amd64 host, or buildx emitted an OCI image index | Build with `--platform=linux/amd64 --provenance=false` |
| Gateway boot exits with a Postgres connection-timeout error on Cloud Run | Service isn't attached to the VPC, or Cloud SQL has no private IP on that VPC | Deploy with `--network` and `--subnet` for Direct VPC egress, and create the Cloud SQL instance with `--no-assign-ip` and `--network` pointing at the same VPC |
| Google Cloud's Agent Platform requests return `403 PERMISSION_DENIED` | Runtime isn't using the `claude-gateway` service account, or the model isn't enabled in Model Garden for the project | Set `--service-account` on Cloud Run or bind Workload Identity on GKE, and enable each Claude model in Model Garden |
| Streaming responses cut off after a fixed duration | Front-end request timeout: the load balancer backend service behind GKE Ingress defaults to 30 seconds and Cloud Run to 300 seconds | Attach a BackendConfig with a raised `timeoutSec` on GKE, or deploy with `--timeout=3600` on Cloud Run |

## Next steps

* [Configuration reference](/docs/en/claude-apps-gateway-config): every `gateway.yaml` option, including `managed.policies` and `telemetry`
* [Deployment and operations](/docs/en/claude-apps-gateway-deploy): IdP setup, health checks, JWT secret rotation, upgrades, and the security model
* [Load-test mode](/docs/en/claude-apps-gateway-config#load_test_mode): load testing a gateway without calling a model provider
* [Claude apps gateway overview](/docs/en/claude-apps-gateway): quickstart and connecting developers