# Claude apps gateway spend limits
Source: https://code.claude.com/docs/en/claude-apps-gateway-spend-limits

Cap each developer's spend through the Claude apps gateway by day, week, or month. Set limits with an Admin API; the gateway enforces them live.

Spend limits cap how much each developer can spend through your [Claude apps gateway](/docs/en/claude-apps-gateway) in a given day, week, or month. When a developer passes their cap, the gateway returns `429` on their following requests until an admin raises the cap, or until the cap resets if it's above \$0. Use spend limits to give each developer, group, or the whole organization a ceiling on a credential everyone shares.

By default, a Claude apps gateway forwards all inference through one shared upstream credential, so your provider's bill attributes everything to that credential, not to individual developers. On Amazon Bedrock, [per-developer AWS cost attribution](/docs/en/claude-apps-gateway-config#per-developer-aws-cost-attribution) changes this.

## Set a cap

To cap spend, add the [`admin:`](/docs/en/claude-apps-gateway-config#admin) block to `gateway.yaml` and restart the gateway. It then serves an admin API at `/v1/organizations/spend_limits` and enforces caps live on inference requests. To create or update a cap, send a `POST` request to that endpoint with `{scope, amount, period}`.

This request sets an org-wide default of \$500 per month for every developer:

```bash theme={null}
curl -sS https://claude-gateway.internal.example.com/v1/organizations/spend_limits \
  -H "x-api-key: $GATEWAY_ADMIN_WRITE_KEY" \
  -H "Content-Type: application/json" \
  -d '{"scope": {"type": "organization"}, "amount": "50000", "period": "monthly"}'
```

This request layers a tighter \$100-per-day cap on each member of the `contractors` group:

```bash theme={null}
curl -sS https://claude-gateway.internal.example.com/v1/organizations/spend_limits \
  -H "x-api-key: $GATEWAY_ADMIN_WRITE_KEY" \
  -H "Content-Type: application/json" \
  -d '{"scope": {"type": "rbac_group", "rbac_group_id": "contractors"}, "amount": "10000", "period": "daily"}'
```

The request body takes these fields:

| Field | Values | Description |
| - | - | - |
| `scope.type` | `user`, `rbac_group`, `organization` | `user` targets one developer by their OpenID Connect (OIDC) `sub`, the stable user ID your identity provider assigns; pass it as `scope.user_id`. `rbac_group` targets an [IdP group](/docs/en/claude-apps-gateway-config#managed) by name; pass it as `scope.rbac_group_id`. `organization` is the org-wide default. The gateway accepts all three; Anthropic's public `POST` is user-only today. |
| `amount` | Whole-number string of USD cents, or `null` | `null` is unlimited. `"0"` is a zero cap, which blocks every request. |
| `period` | `daily`, `weekly`, `monthly` | A scope can hold one cap per period, and each enforces independently: a developer is blocked if over any of them. |

A group or organization cap is a per-seat default that each member inherits. To give a whole group one monthly budget, [set a pooled budget](/docs/en/claude-apps-gateway-config#pooled-budget-order). Pooled budgets require v2.1.316 or later on each gateway replica.

For each period, a developer's effective cap resolves in this order:

1. A per-user override
2. The most restrictive of their group caps, or the least restrictive if you set [`admin.group_limit_mode: max`](/docs/en/claude-apps-gateway-config#admin)
3. The org default
4. Unlimited

### Authenticate to the admin API

Send one of:

* An `x-api-key` header matching a key in [`admin.write_keys`](/docs/en/claude-apps-gateway-config#admin) for full access, or `admin.read_keys` for `GET`-only access. Each key carries an `id` that appears in the audit log as `admin-key:<id>`, so give Terraform, CI, and each automation its own.
* A gateway bearer token whose `groups` claim includes one of [`admin.admin_groups`](/docs/en/claude-apps-gateway-config#admin). This is full access and audits as `oidc:<sub>`, so prefer it for human admins.

## How enforcement works

When a developer is over any cap, their `/v1/messages` requests fail with:

* **Status**: `429`
* **Error type**: `billing_error`
* **Header**: `x-should-retry: false`

Caps reset at 00:00 UTC. Weekly caps reset on Monday, and monthly caps on the first of the month.

For a cap above `"0"`, the message gives the UTC date that cap resets. If you set [`admin.blocked_message`](/docs/en/claude-apps-gateway-config#admin), the gateway appends it, as in this example:

```text theme={null}
spend limit reached · resets Dec 1 · request an increase at https://go.example.com/claude-limits
```

For a `"0"` cap, which a reset doesn't lift, the message has no date. When a developer exceeds several caps at once, the message describes the cap that resets last. The response also carries a `retry-after` header with the seconds until that cap's period ends.

Before v2.1.319 on the gateway server, the message named the period and reset time, such as `spend limit reached (daily; resets 2026-08-08 00:00 UTC)`. Before v2.1.225, the message was `spend limit reached` with no period, reset time, or `retry-after` header.

### How requests are priced

After each response, a usage meter reads the token counts and adds the cost to the daily, weekly, and monthly counters. The amounts are USD estimates; for billing, reconcile against your provider's usage reporting.

The meter picks each request's rates in this order:

1. A matching [`pricing.overrides`](/docs/en/claude-apps-gateway-config#pricing) row for the upstream that served the request. Requires v2.1.227 or later.
2. List price for the upstream model ID, the string the gateway sends to the provider, when the Claude Code cost table recognizes it. The table accepts Anthropic, Amazon Bedrock, Google Cloud's Agent Platform, and Microsoft Foundry ID forms.
3. List price for the [`models[].id`](/docs/en/claude-apps-gateway-config#models) you mapped to that upstream ID, for upstream strings that carry no model name, such as an Amazon Bedrock application-inference-profile ARN or a Microsoft Foundry deployment name. Requires v2.1.218 or later.
4. The unknown-model tier of \$5/\$25 per million input/output tokens, so an ID the meter can't place is never free. The gateway warns at boot and once per ID at runtime when it uses this tier.

Whichever rate applies, the meter then multiplies the amount by [`pricing.multiplier`](/docs/en/claude-apps-gateway-config#pricing), default `1`. Requires a gateway server running Claude Code v2.1.227 or later.

When a streamed response ends without the upstream's final token counts, the meter estimates the output at about four characters per token.

#### Long-prompt rates

The list price for [Claude Haiku 5.5](https://platform.claude.com/docs/en/models/haiku-5-5/overview) has a [higher rate for prompts over a token threshold](/docs/en/model-config#haiku-5-5-context-window-and-pricing). When Haiku 5.5 serves a request whose prompt exceeds the threshold, a gateway server running Claude Code v2.1.293 or later prices the whole request at that rate. The meter counts input tokens, cache reads, and cache writes toward that threshold.

If one of your `pricing.overrides` rows matches the request, that row's rates apply at any prompt length, unless the row sets [`long_prompt`](/docs/en/claude-apps-gateway-config#pricing).

### Postgres availability

The gateway's spend check queries Postgres with a two-second timeout. You choose what happens to a request when the store is unreachable or times out:

* **Fail open, the default**: the request proceeds, the gateway logs warnings, and the response omits the `anthropic-ratelimit-unified-*` headers
* **Fail closed**: set [`enforcement.fail_closed_on_error: true`](/docs/en/claude-apps-gateway-config#enforcement) to return a `429 billing_error` with the message `spend limit unavailable` and no period, reset time, or `retry-after` header

Fail-open only helps while your load balancer or orchestrator still routes traffic to the gateway. See [Outage behavior](/docs/en/claude-apps-gateway-deploy#outage-behavior) for `store.readiness_grace_seconds`, which keeps replicas passing their readiness check through a short outage.

### Usage warnings in Claude Code

Claude Code warns a developer once utilization passes 75% and again past 95% of their most-consumed cap. When the gateway blocks a request, Claude Code shows the gateway's `429` message, including your `admin.blocked_message`. It also shows the cap in `/usage` and passes it to the developer's [status line](/docs/en/statusline#spend-limit-fields) script.

Each display needs a minimum Claude Code version on the developer's machine and on the gateway server:

| What the developer sees | Developer's machine | Gateway server |
| :- | :- | :- |
| Usage warnings at 75% and 95% | v2.1.225 or later | v2.1.225 or later |
| A **Spend limit** bar in `/usage` with the percentage of their cap used and when it resets, and a `rate_limits.spend_limit` object in the status line input | v2.1.251 or later | v2.1.225 or later |
| Their estimated spend and the cap in US dollars in the **Spend limit** bar, such as "\$271.40 / \$500.00 spent this month", and the same amounts plus the cap's period in the status line input | v2.1.284 or later | v2.1.284 or later |
| On a gateway with an [`admin:`](/docs/en/claude-apps-gateway-config#admin) block, when no cap applies to them, their estimated spend under **Spend (UTC)** in `/usage`, such as "\$13.06 today · \$80.76 this week · \$272.06 this month" | v2.1.319 or later | v2.1.319 or later |

The warnings and the percentage come from the `anthropic-ratelimit-unified-*` headers, which the gateway adds to each successful `/v1/messages` response for a developer who has a cap. The spend a developer sees is the gateway's own [estimate](#how-requests-are-priced), the same figure it enforces the cap with.

Claude Code reads the dollar amounts with a separate request to the gateway, which it sends even if you set `CLAUDE_CODE_DISABLE_NONESSENTIAL_TRAFFIC` on developers' machines. Before v2.1.295, Claude Code skipped that request when the variable was set, and `/usage` and the status line showed the percentage and the reset date, with no dollar amounts.

## Admin API reference

This table lists the admin endpoints that a Claude apps gateway serves:

| Method and path | Description |
| - | - |
| `GET /v1/organizations/spend_limits` | List configured caps, optionally filtered to one `scope_type` of `organization`, `rbac_group`, or `user`. Query: `?limit=&after_id=&before_id=&scope_type=`. |
| `POST /v1/organizations/spend_limits` | Create or update a cap for `{scope, period}`. |
| `GET /v1/organizations/spend_limits/{id}` | Fetch one cap by its `spl_`-prefixed ID. |
| `DELETE /v1/organizations/spend_limits/{id}` | Delete one cap. Returns `{type: "spend_limit_deleted", id}`. |
| `GET /v1/organizations/spend_limits/effective` | Resolved cap and to-date spend per principal per period. |
| `GET /v1/organizations/spend_limits/audit` | Admin mutation trail, newest-first. Query: `?limit=&after_id=`. |
| `GET /v1/organizations/analytics/cost` | Cost report: spend in USD cents for a range of up to 31 days from the required `starting_at` timestamp. For a row per developer or group, set `group_by[]` to `actor` or `rbac_group_id`. A developer in several groups counts in each group's row. Query: `?starting_at=&ending_at=&time_bucket_width=&group_by[]=&actor_ids[]=&rbac_group_ids[]=&order_by=&order=&limit=&page=`. Requires gateway v2.1.317 or later. |

Conventions mirror Anthropic's [Admin API](https://platform.claude.com/docs/en/manage-claude/admin-api):

* Cap amounts as whole-number strings of USD cents; `POST` rejects any other `currency` with `400`
* The `{type: "error", error: {type, message}, request_id}` error envelope
* A `request-id` response header on admin responses, success or error; error bodies also carry it as `request_id`

Every mutation writes a before/after row to `admin_audit` in the same transaction, attributed to `admin-key:<id>` or `oidc:<sub>`.

The gateway doesn't serve Anthropic's `spend_limit_increase_requests` endpoints.

### `/effective`

`GET /v1/organizations/spend_limits/effective` returns Anthropic's `SpendSummary` schema: each row is a principal for a period, with the resolved cap, period-to-date spend, and an `actor` object. Gateway-specific differences:

* `user_id` is the OIDC `sub`.
* `actor.name` and `actor.email_address` are `null` until the principal's first inference request through the gateway. The gateway has no user directory; it records last-seen values from each user's own session JWT.
* Each row also carries a `groups` array, the principal's last-seen IdP groups.
* Without a `user_ids[]` filter, it lists principals with recorded spend, because the gateway can't enumerate all org members.

The `/effective` endpoint accepts these query parameters:

| Query parameter | Description |
| - | - |
| `user_ids[]` | Repeatable. Filter to specific principals by OIDC `sub`. |
| `period[]` | Repeatable. Filter to `daily`, `weekly`, or `monthly` rows. |
| `sort` | `spend_desc` lists top spenders first. Requires exactly one `period[]`. |
| `q` | Case-insensitive substring filter over the OIDC `sub`, last-seen email, and last-seen display name. |
| `limit` / `page` | Page size, 1–1000 with a default of 20, and the opaque cursor from the previous response's `next_page`. |

> [!WARNING]
>
> `q=`, `user_ids[]=`, `page=`, and the cost report's `actor_ids[]=` ride GET query strings, so any fronting proxy or load balancer captures them in its access logs. If your PII log policy is strict, scrub these parameters there. A `page=` token contains the last row's identifying values as base64url.

### `/audit`

The `/audit` endpoint returns the spend-limit mutation trail: who changed which cap, with before/after snapshots, newest-first.

### Pagination

To get another page from one of these endpoints, pass the cursor that it takes:

* **`/spend_limits`**: pass a `spl_…` ID as either the `after_id` or the `before_id` parameter. Results are ordered by creation.
* **`/effective`**: pass the previous response's `next_page` token as the `page` parameter
* **`/audit`**: pass the numeric `id` of the last event on the previous page as the `after_id` parameter

The `limit` parameter sets a page size from 1 to 1000. The default is 100 on `/audit` and 20 on the other two.

## Log spend by group

To see what each team or project spends, pick a group that your IdP sends for its members, and set that group in their Claude Code settings. The gateway then logs that group with the tokens and cost of their requests. Caps, pooled budgets, and routing stay as they are.

Before you start, upgrade each gateway replica to Claude Code v2.1.327 or later. Developers' machines also need v2.1.327 or later.

**1. Set billing_group_tag on the gateway**

In the [`admin:`](/docs/en/claude-apps-gateway-config#admin) block of `gateway.yaml`, set the `billing_group_tag` key to a short label such as `team`, and redeploy. The label stays between Claude Code and the gateway.

```yaml gateway.yaml theme={null}
admin:
  billing_group_tag: team
```

If this is the first `admin:` block in `gateway.yaml`, [spend tracking](#how-enforcement-works) also turns on when you redeploy, and developers see their spend in [`/usage`](#usage-warnings-in-claude-code).

**2. Have developers sign in again**

Have developers run `/login` to pick up the change, or wait up to [`session.ttl_hours`](/docs/en/claude-apps-gateway-config#session) for their sign-ins to renew.

**3. Set the group in Claude Code**

At any [settings level](/docs/en/settings#settings-precedence), set the [`attributionProject`](/docs/en/settings-reference#usage-through-a-claude-apps-gateway) key to the group. Spell it as your IdP sends it, letter case included. If Microsoft Entra ID sends group [Object IDs](/docs/en/claude-apps-gateway-deploy#configure-microsoft-entra-id), set the group's Object ID.

This repository settings file names the `payments` group and applies once the developer [trusts the folder](/docs/en/permissions#project-allow-rules-and-workspace-trust):

```json .claude/settings.json theme={null}
{
  "attributionProject": "payments"
}
```

**4. Total the cost for each group**

In the gateway's [audit log](/docs/en/claude-apps-gateway-deploy#logs), find the `spend.metered` event for each request that counts toward spend:

```json theme={null}
{"ts":"2026-11-12T12:42:56.799Z","evt":"spend.metered","request_id":"d4be8cb3-143f-430c-9898-bbe6c7129127","sub":"robin-0001","billing_group":"payments","model":"claude-opus-4-7","input_tokens":100000,"output_tokens":20000,"cache_read_input_tokens":0,"cache_creation_input_tokens":0,"cents":100}
```

Add up the `cents` field, the gateway's [estimate](#how-requests-are-priced) of the cost in US cents, for each `billing_group` value. Keep the events in your log pipeline, because the gateway doesn't store them.

To set the group from the gateway, serve the `attributionProject` key in a gateway [policy](/docs/en/claude-apps-gateway-config#managed). If you create a policy for this, it can replace a developer's [current policy](/docs/en/claude-apps-gateway-config#apply-every-matching-policy) or [endpoint-managed settings](/docs/en/managed-settings#how-claude-code-combines-managed-sources).

To include Claude Desktop's Code tab in a group's total, first meet the conditions in [Apply `code` settings in the Code tab](/docs/en/claude-apps-gateway-config#apply-code-settings-in-the-code-tab). Then put a setting, such as `attributionProject`, under a gateway policy's `code` key. In the same edit, [rename every `cli` block to `code`](/docs/en/claude-apps-gateway-config#choose-cli-or-code) so the gateway can start. Spend from Cowork, Chat, and other Code tab sessions can be missing from the total.

### Fix spend missing from a group's total

If a developer's spend is missing from their group's total, find their `spend.metered` events with no `billing_group` field and check those for a `billing_group_ignored` field:

* **`billing_group_ignored: true`**: your IdP didn't send the group that the request named. Compare the developer's `attributionProject` value with the `groups` array that the [admin API](#authenticate-to-the-admin-api)'s [`/effective`](#%2Feffective) endpoint returns for them.

  Microsoft Entra ID omits groups for a developer in more than 200 groups. Have Entra [send fewer groups](https://learn.microsoft.com/en-us/security/zero-trust/develop/configure-tokens-group-claims-app-roles#group-overages) and [keep the ones that your settings name](/docs/en/claude-apps-gateway-deploy#request-headers-too-large-after-sign-in).
* **No `billing_group_ignored` field**: check that the developer has set `attributionProject`, runs v2.1.327 or later, and trusts the repository's folder. If they signed in before you set `billing_group_tag`, have them run `/login`. If the developer uses Claude Desktop's Code tab, check the conditions in [Apply `code` settings in the Code tab](/docs/en/claude-apps-gateway-config#apply-code-settings-in-the-code-tab).

Ignore the event from Claude Code's usage-limits check, such as at startup. It has no group and shows one output token at most.

## Data lifecycle

The Claude apps gateway keeps these spend-related tables, and an hourly sweep enforces the retention windows:

| Table | Contents | Retention |
| - | - | - |
| `spend` | Per-principal period-to-date counters in cents | [`admin.spend_retention_months`](/docs/en/claude-apps-gateway-config#admin), default 13 |
| `spend_limits` | The configured caps and pooled budgets | Until deleted via the API |
| `admin_audit` | The mutation trail | [`admin.audit_retention_days`](/docs/en/claude-apps-gateway-config#admin), default 365 |
| `principal_emails` | Each principal's last-seen email, display name, and IdP groups. Contains PII. | [`admin.identity_retention_days`](/docs/en/claude-apps-gateway-config#admin) since last activity, default 90 |
| `principal_groups` | From gateway v2.1.317, the IdP groups in each principal's tokens, by UTC day. Contains PII. | [`admin.identity_retention_days`](/docs/en/claude-apps-gateway-config#admin) from the row's day, default 90 |
| `pooled_spend` | From gateway v2.1.316, each group's monthly spend against its pooled budget, in cents. | [`admin.spend_retention_months`](/docs/en/claude-apps-gateway-config#admin), default 13 |

When a developer leaves, delete any per-user cap via `DELETE /v1/organizations/spend_limits/{id}`; their spend and identity rows age out on the retention windows listed in this section.

## Related

* [`admin` and `enforcement` configuration](/docs/en/claude-apps-gateway-config#admin): enabling the admin API and tuning retention
* [Deployment guide](/docs/en/claude-apps-gateway-deploy#postgres): Postgres schema and backup guidance