# Claude Code with Claude Models on Google Cloud (Anthropic managed)
Source: https://code.claude.com/docs/en/claude-models-on-google-cloud-anthropic-managed

Configure Claude Code to use the Claude API that Anthropic runs through your Google Cloud project, with Google Cloud credentials, IAM, and Marketplace billing.

Claude Models on Google Cloud (Anthropic managed) is the Claude API, run by Anthropic and reached through your Google Cloud project. To use it from Claude Code, sign in to Google Cloud and set three environment variables. To use it in the **Code** tab of the Claude Desktop app, follow the [Claude Desktop setup guide](https://claude.com/docs/third-party/claude-desktop/google-cloud-anthropic-managed).

> [!NOTE]
>
> Google Cloud also offers Claude through Google Cloud's Agent Platform, formerly Vertex AI, which Google manages. If you use Agent Platform, follow [Claude Code on Google Cloud's Agent Platform](/docs/en/google-vertex-ai) instead. To find out which one you use, see [Which offering are you using?](https://platform.claude.com/docs/en/build-with-claude/claude-models-on-google-cloud/overview#which-offering-are-you-using)

## Prerequisites

Before you start, make sure you have the following:

* [Claude Code](/docs/en/setup#install-claude-code) v2.1.307 or later
* A Google Cloud project where the [account setup](https://platform.claude.com/docs/en/build-with-claude/claude-models-on-google-cloud/anthropic-managed#set-up-your-account) is complete
* The `roles/claude.user` [IAM role](https://platform.claude.com/docs/en/build-with-claude/claude-models-on-google-cloud/anthropic-managed#iam-roles) on that project, for each Google account or service account that runs Claude Code
* Your project ID and your [workspace ID](https://platform.claude.com/docs/en/build-with-claude/claude-models-on-google-cloud/anthropic-managed#find-your-workspace-id), which starts with `wrkspc_`
* The [gcloud CLI](https://cloud.google.com/sdk/docs/install), if you sign in with a Google account rather than with a service account key file

## Set up Claude Code

To connect Claude Code to your Google Cloud project, follow these steps:

**1. Create Application Default Credentials**

> [tab] Google account
>
> Run this command in your shell, and sign in with the Google account that has the `roles/claude.user` role:
>
> ```bash theme={null}
> gcloud auth application-default login
> ```
>
> If `GOOGLE_APPLICATION_CREDENTIALS` is set, unset it. While that variable is set, Claude Code uses the file it names and ignores the credentials that the command saves.

> [tab] Service account key file
>
> In the shell or CI job that runs Claude Code, set `GOOGLE_APPLICATION_CREDENTIALS` to the path of a [service account key file](https://docs.cloud.google.com/iam/docs/keys-create-delete). For other credential sources, see [how to authenticate](https://platform.claude.com/docs/en/build-with-claude/claude-models-on-google-cloud/anthropic-managed#authentication).

**2. Add the variables to your settings**

Add three variables to the `env` block of your [user settings file](/docs/en/settings), `~/.claude/settings.json`. If the file doesn't exist, create it with this content:

```json theme={null}
{
  "env": {
    "CLAUDE_CODE_USE_ANTHROPIC_GOOGLE_CLOUD": "1",
    "ANTHROPIC_GOOGLE_CLOUD_PROJECT": "my-project-id",
    "ANTHROPIC_GOOGLE_CLOUD_WORKSPACE_ID": "wrkspc_01ABCDEFGHIJKLMN"
  }
}
```

Use your own project ID and [workspace ID](https://platform.claude.com/docs/en/build-with-claude/claude-models-on-google-cloud/anthropic-managed#find-your-workspace-id) in place of `my-project-id` and the `wrkspc_` value.

To configure a single shell or a CI job instead, set the same three variables in that environment.

**3. Check the provider**

Run `claude` in your shell, then run `/status` at the Claude Code prompt. In a CI job, run [`claude auth status --text`](/docs/en/cli-reference) instead. Confirm that the `API provider` line contains `on Google Cloud`.

**4. Send a test prompt**

If the `API provider` line contains `on Google Cloud`, send a prompt, or run `claude -p "hello"` in a CI job. A reply confirms that your credentials and IAM role work.

If you don't see `on Google Cloud`, or Claude Code shows an error, [troubleshoot the provider setup](#troubleshooting).

### Set up Claude Code for a team

Put the `env` block from step 2 of [Set up Claude Code](#set-up-claude-code) in a [managed settings](/docs/en/managed-settings) file on each developer's machine. Grant each developer the `roles/claude.user` role on the project, and have each one run `gcloud auth application-default login` on their own machine.

## Pin model versions

If you deploy to a team, [pin the model IDs](/docs/en/model-config#pin-models-for-third-party-deployments), so a Claude Code update doesn't move everyone to a newer model at once. Add these variables to the `env` block that holds the three variables from [Set up Claude Code](#set-up-claude-code):

```json theme={null}
{
  "env": {
    "ANTHROPIC_DEFAULT_OPUS_MODEL": "claude-opus-5-5",
    "ANTHROPIC_DEFAULT_SONNET_MODEL": "claude-sonnet-5-5",
    "ANTHROPIC_DEFAULT_FABLE_MODEL": "claude-fable-5-1",
    "ANTHROPIC_DEFAULT_HAIKU_MODEL": "claude-haiku-4-5-20251001"
  }
}
```

Use the Claude API model IDs that you want from [Models overview](https://platform.claude.com/docs/en/about-claude/models/overview) in place of the example values.

## Environment variables

This table lists the environment variables for this provider:

| Variable | Required | Description |
| - | - | - |
| `CLAUDE_CODE_USE_ANTHROPIC_GOOGLE_CLOUD` | Yes | Set to `1` to send model requests to Claude Models on Google Cloud (Anthropic managed) |
| `ANTHROPIC_GOOGLE_CLOUD_WORKSPACE_ID` | Yes, unless you set `ANTHROPIC_GOOGLE_CLOUD_BASE_URL` | Your workspace ID |
| `ANTHROPIC_GOOGLE_CLOUD_PROJECT` | Recommended | Your Google Cloud project ID. Without it, Claude Code uses `GOOGLE_CLOUD_PROJECT` |
| `ANTHROPIC_GOOGLE_CLOUD_LOCATION` | No | The [location](https://platform.claude.com/docs/en/build-with-claude/claude-models-on-google-cloud/anthropic-managed#project-location-and-workspace-resolution) in the request URL. Defaults to `global` |
| `ANTHROPIC_GOOGLE_CLOUD_BASE_URL` | No | Replaces the base URL that Claude Code builds from the project, location, and workspace ID, for example with the address of an [LLM gateway](/docs/en/llm-gateway). Claude Code appends the API path, such as `/v1/messages` |
| `CLAUDE_CODE_SKIP_ANTHROPIC_GOOGLE_CLOUD_AUTH` | No | Set to `1` when a gateway attaches the Google credentials itself, so that Claude Code sends no Google access token |

## Claude Code features that aren't available

With Claude Models on Google Cloud (Anthropic managed), the features you can't use include:

* [Fast mode](/docs/en/fast-mode#use-fast-mode-on-claude-models-on-google-cloud-anthropic-managed) in the Code tab of [Claude Desktop](/docs/en/desktop)
* [Remote Control](/docs/en/remote-control) and [cloud sessions](/docs/en/claude-code-on-the-web)
* [MCP connectors from claude.ai](/docs/en/mcp#use-mcp-servers-from-claude-ai)
* [Channels](/docs/en/channels)
* The [`/design-sync` and `/import` commands](/docs/en/commands#all-commands)
* [Server-managed settings](/docs/en/server-managed-settings). To enforce settings for your team, use [managed settings](/docs/en/managed-settings) on each machine instead

To see other features that are unavailable or partially supported, select the **Google Cloud (Anthropic managed)** tab in the [feature availability summary](/docs/en/feature-availability#summary-by-provider).

## Auto mode checks

In [auto mode](/docs/en/permission-modes#eliminate-prompts-with-auto-mode), Claude Code asks Claude Models on Google Cloud (Anthropic managed) by default to check Claude's actions before they run. For what happens in a session without the checks, see [Server-side classifier review](/docs/en/permission-modes#server-side-classifier-review).

To confirm the checks are running for the main conversation, use the test that matches how you connect:

* **Directly**: on Claude Code v2.1.319 or later, send a prompt in auto mode and wait for the reply. Then run `/status` and look for `Enabled` in the **Auto mode server** row.
* **Through a gateway or proxy**: follow [Debug auto mode checks](/docs/en/llm-gateway-protocol#debug-auto-mode-checks).

## Troubleshooting

If Claude Code asks you to log in, or the `API provider` line in `/status` doesn't contain `on Google Cloud`:

* Make sure `CLAUDE_CODE_USE_ANTHROPIC_GOOGLE_CLOUD` is `1`
* Make sure `claude --version` prints 2.1.307 or later
* Remove `CLAUDE_CODE_USE_BEDROCK`, `CLAUDE_CODE_USE_FOUNDRY`, and `CLAUDE_CODE_USE_ANTHROPIC_AWS` from your shell and your [settings files](/docs/en/settings#find-or-create-your-settings-files)

`CLAUDE_CODE_USE_VERTEX` can stay set. After you change a variable, restart Claude Code. If `/status` doesn't show the change, see [A value you set is ignored](/docs/en/settings#a-value-you-set-is-ignored).

### `No workspace ID found`

Set `ANTHROPIC_GOOGLE_CLOUD_WORKSPACE_ID` to your [workspace ID](https://platform.claude.com/docs/en/build-with-claude/claude-models-on-google-cloud/anthropic-managed#find-your-workspace-id), then restart Claude Code. Ignore the `workspaceId` constructor option that the message mentions. It's for developers who call Anthropic's SDK from their own code.

### `No project was given`

Set `ANTHROPIC_GOOGLE_CLOUD_PROJECT` to your Google Cloud project ID, then restart Claude Code.

### `Could not load Google Cloud credentials`

Repeat step 1 of [Set up Claude Code](#set-up-claude-code), with a new key if you use a service account key file.

### `Google Cloud credentials expired or invalid`

If the message tells you to refresh your Google Cloud credentials, repeat step 1 of [Set up Claude Code](#set-up-claude-code). With a service account key file, use a new key.

### `Google Cloud authentication failed`

Follow the steps for [`Google Cloud credentials expired or invalid`](#google-cloud-credentials-expired-or-invalid). If that doesn't clear the error:

* **Project**: in `/status`, make sure the `GCP project` line names your project. If it names another project, or there's no such line, follow [`No project was given`](#no-project-was-given)
* **Workspace**: in `/status`, make sure the `Workspace ID` line shows your workspace ID. If it shows another, follow [`No workspace ID found`](#no-workspace-id-found)
* **IAM role**: make sure the Google account or service account that runs Claude Code has `roles/claude.user` or `roles/claude.admin` on the project in the `GCP project` line. To grant the role, use [the service's grant command](https://platform.claude.com/docs/en/build-with-claude/claude-models-on-google-cloud/anthropic-managed#before-making-api-calls), or ask a project admin to grant it
* **Service**: make sure the `claude.googleapis.com` service is enabled on the project in the `GCP project` line. To enable it, follow [the service's account setup steps](https://platform.claude.com/docs/en/build-with-claude/claude-models-on-google-cloud/anthropic-managed#set-up-your-account), or ask a project admin to enable it

## Related resources

* [Claude Models on Google Cloud (Anthropic managed)](https://platform.claude.com/docs/en/build-with-claude/claude-models-on-google-cloud/anthropic-managed): account setup, IAM roles, billing, data retention, and feature support
* [Enterprise deployment overview](/docs/en/third-party-integrations): the other ways to deploy Claude Code, and proxy and gateway setup
* [Model configuration](/docs/en/model-config): model aliases, pinning a model version, and restricting which models users can select