# Claude Code on Claude Platform on AWS
Source: https://code.claude.com/docs/en/claude-platform-on-aws

Configure Claude Code to use the Anthropic-operated Claude API with AWS authentication, IAM access control, and AWS Marketplace billing.

**Deploying Claude Code across your organization?** Talk to sales about enterprise plans, SSO, and centralized billing.

View plans
Contact sales

Claude Platform on AWS is the Anthropic-operated Claude API with AWS authentication, IAM access control, and AWS Marketplace billing. Requests reach Anthropic's API directly, so you can use the same models and API features as the [Claude API](https://platform.claude.com/docs) on the same release schedule.

Use this guide to point Claude Code at a workspace you've already provisioned through Claude Platform on AWS. For the AWS subscription and workspace setup that comes before this, see the [Claude Platform on AWS documentation](https://platform.claude.com/docs/en/build-with-claude/claude-platform-on-aws).

> [!NOTE]
>
> Subscribing through AWS Marketplace provisions a new Anthropic organization tied to your AWS account. This organization is separate from any organization you already have with Anthropic, and credentials don't transfer between them. Use the workspace ID and API keys from the AWS-linked organization, not from a pre-existing Claude Console account.

Some Claude Code features are unavailable or work differently on Claude Platform on AWS. See the [feature availability matrix](/docs/en/feature-availability#summary-by-provider) and the [features that need feature-flag fetching](/docs/en/env-vars#features-that-need-feature-flag-fetching).

> [!NOTE]
>
> To use Claude Platform on AWS in the **Code** tab of the Claude Desktop app, see [Deploy Claude Desktop on 3P with Claude Platform on AWS](https://claude.com/docs/third-party/claude-desktop/claude-platform-on-aws).

## Prerequisites

Before configuring Claude Code, you need:

* An active Claude Platform on AWS subscription through AWS Marketplace
* A workspace in your AWS-linked Anthropic organization, with its workspace ID
* An IAM principal with permission to invoke the Anthropic service, or an API key scoped to the workspace
* AWS credentials in your environment, in `~/.aws/credentials`, or from an attached IAM role if you want SigV4 authentication. The AWS CLI is required only for the SSO login flow.

## Setup

### 1. Configure AWS credentials

Claude Code supports two authentication methods for Claude Platform on AWS. Choose the method that fits how your team manages access:

* [AWS credentials with SigV4](#use-aws-credentials-with-sigv4): authenticate as an IAM principal, with credentials from the standard AWS credential chain
* [Workspace API key](#use-a-workspace-api-key): authenticate with a long-lived key you generate in the AWS Console

#### Use AWS credentials with SigV4

Claude Code signs requests with SigV4 using the standard AWS credential chain: environment variables, shared credentials in `~/.aws/credentials`, IAM roles, AWS SSO sessions, and any other sources the AWS SDK supports.

For local use, log in with the AWS CLI before starting Claude Code. The example below uses an SSO profile, but any method that produces credentials in the standard locations works.

```bash theme={null}
aws sso login --profile my-profile
export AWS_PROFILE=my-profile
```

For CI and automation, give the runner an IAM role with permission to invoke the Anthropic service and set `AWS_REGION`. The credential chain picks the role up automatically.

If your SSO credentials expire mid-session, configure [`awsAuthRefresh`](/docs/en/amazon-bedrock#advanced-credential-configuration) so Claude Code re-runs your login command and retries instead of failing. Add the command to your [settings file](/docs/en/settings), such as `~/.claude/settings.json`:

```json theme={null}
{
  "awsAuthRefresh": "aws sso login --profile my-profile"
}
```

Claude Code also runs this command at startup when it can't validate your existing AWS credentials.

With `awsAuthRefresh` configured, run `/login`, select **3rd-party platform**, then select **Claude Platform on AWS · refresh credentials** under **Using 3rd-party platforms**. Claude Code runs the configured command and re-reads your AWS credentials without a restart.

#### Use a workspace API key

A workspace API key is a long-lived secret, useful when you don't want to manage federated AWS credentials. Generate one in the AWS Console under **Claude Platform on AWS → API keys** and set it as `ANTHROPIC_AWS_API_KEY`:

```bash theme={null}
export ANTHROPIC_AWS_API_KEY=your-workspace-api-key
```

The key is sent as `x-api-key` and takes precedence over SigV4, so any AWS credentials in your environment are ignored. API keys from a separate Claude Console organization won't work here.

Treat workspace API keys like any other production credential. The [user settings file](/docs/en/settings) `env` block is a convenient way to scope the key to your machine without exporting it globally.

> [!NOTE]
>
> The `/login` and `/logout` commands don't sign you into a claude.ai subscription for Claude Platform on AWS. Authentication runs through your AWS credentials or workspace API key.

### 2. Configure Claude Code

Set the environment variables that route Claude Code through Claude Platform on AWS instead of the default Anthropic API.

```bash theme={null}
export CLAUDE_CODE_USE_ANTHROPIC_AWS=1
export ANTHROPIC_AWS_WORKSPACE_ID=wrkspc_01ABCDEFGHIJKLMN
export AWS_REGION=us-east-1
```

`ANTHROPIC_AWS_WORKSPACE_ID` is required. Claude Code sends it on every request as the `anthropic-workspace-id` header. Replace the example `wrkspc_01ABCDEFGHIJKLMN` value with your own workspace ID from your Claude Platform on AWS setup.

Claude Code computes the base URL as `https://aws-external-anthropic.{region}.api.aws` from the AWS region, which it resolves with the [same precedence as Amazon Bedrock](/docs/en/amazon-bedrock#3-configure-claude-code). To override the URL directly, set `ANTHROPIC_AWS_BASE_URL`.

Claude Platform on AWS is opt-in even when AWS credentials are present in your environment. Amazon Bedrock and Microsoft Foundry take precedence in provider routing, so unset `CLAUDE_CODE_USE_BEDROCK` and `CLAUDE_CODE_USE_FOUNDRY` if they're set.

### 3. Pin model versions

Claude Platform on AWS uses the same model IDs as the direct Claude API.

Model aliases such as `opus` resolve to Claude Code's built-in defaults for Claude Platform on AWS, which can lag the newest release. For each alias's default version, see [Model aliases](/docs/en/model-config#model-aliases).

If you deploy Claude Code to a team, pin the model IDs explicitly so a new release doesn't move everyone at once:

```bash theme={null}
export ANTHROPIC_DEFAULT_FABLE_MODEL=claude-fable-5
export ANTHROPIC_DEFAULT_OPUS_MODEL=claude-opus-4-8
export ANTHROPIC_DEFAULT_SONNET_MODEL=claude-sonnet-5
export ANTHROPIC_DEFAULT_HAIKU_MODEL=claude-haiku-4-5
```

For the full list of model IDs and aliases, see [Models overview](https://platform.claude.com/docs/en/about-claude/models/overview). For other model-related variables, see [Model configuration](/docs/en/model-config).

[Prompt caching](/docs/en/prompt-caching) is enabled automatically. To request a 1-hour cache TTL instead of the 5-minute default, set `ENABLE_PROMPT_CACHING_1H=1`. The API bills 1-hour cache writes at a higher rate. See [prompt caching pricing](https://platform.claude.com/docs/en/build-with-claude/prompt-caching#pricing) for the rates.

To set different TTLs for your main conversation and for the requests Claude Code makes outside it, [choose the TTL yourself](/docs/en/prompt-caching#choose-the-ttl-yourself).

### 4. Launch and verify

Start Claude Code and confirm the routing:

```bash theme={null}
claude
```

The startup banner shows `Claude Platform on AWS` when the provider is active. Run `/status` to check the details: the `API provider` line reads `Claude Platform on AWS`, and the output includes your `Workspace ID`, the `AWS region`, and the `Claude Platform on AWS base URL` if you set an override.

## Use the Agent SDK

The [Agent SDK](/docs/en/agent-sdk/overview) reads the same environment variables as the CLI, so any program that spawns the Claude Code subprocess can target Claude Platform on AWS by exporting `CLAUDE_CODE_USE_ANTHROPIC_AWS`, `ANTHROPIC_AWS_WORKSPACE_ID`, and either `ANTHROPIC_AWS_API_KEY` or AWS credentials before the call.

```typescript theme={null}
import { query } from "@anthropic-ai/claude-agent-sdk";

process.env.CLAUDE_CODE_USE_ANTHROPIC_AWS = "1";
process.env.ANTHROPIC_AWS_WORKSPACE_ID = "wrkspc_01ABCDEFGHIJKLMN";
process.env.AWS_REGION = "us-east-1";

for await (const msg of query({ prompt: "What's in this repo?" })) {
  console.log(msg);
}
```

This example relies on the ambient AWS credential chain for SigV4. To authenticate with a workspace API key instead, set `ANTHROPIC_AWS_API_KEY` the same way. For the broader Agent SDK surface, see [Agent SDK overview](/docs/en/agent-sdk/overview).

## Route through a corporate proxy

To route traffic through a proxy or [LLM gateway](/docs/en/llm-gateway), set `ANTHROPIC_AWS_BASE_URL` to the proxy's address. Claude Code sends requests to that URL with the same workspace and authentication headers, so any gateway that forwards them unchanged works.

```bash theme={null}
export CLAUDE_CODE_USE_ANTHROPIC_AWS=1
export ANTHROPIC_AWS_WORKSPACE_ID=wrkspc_01ABCDEFGHIJKLMN
export ANTHROPIC_AWS_BASE_URL=https://anthropic-proxy.example.com
```

If your gateway signs requests itself, set `CLAUDE_CODE_SKIP_ANTHROPIC_AWS_AUTH=1` so Claude Code sends unsigned requests and lets the gateway add SigV4 headers before forwarding to AWS. If the gateway requires its own token, set it in `ANTHROPIC_AUTH_TOKEN`.

```bash theme={null}
export CLAUDE_CODE_USE_ANTHROPIC_AWS=1
export CLAUDE_CODE_SKIP_ANTHROPIC_AWS_AUTH=1
export ANTHROPIC_AWS_WORKSPACE_ID=wrkspc_01ABCDEFGHIJKLMN
export ANTHROPIC_AWS_BASE_URL=https://anthropic-proxy.example.com
```

## Troubleshooting

Run `/status` to see the resolved provider and any explicitly configured workspace ID, region, base URL override, and auth-skip setting. This is the fastest way to confirm Claude Code is targeting Claude Platform on AWS at all.

### `403 Forbidden` or `AccessDenied` on every request

The IAM principal Claude Code resolved likely lacks permission to invoke the Anthropic service in your workspace. Check the role attached to your AWS profile or the runner that started Claude Code. Verify that it has the `aws-external-anthropic` actions documented in the [IAM action reference](https://platform.claude.com/docs/en/api/claude-platform-on-aws-iam-actions) and the [AWS STS actions](https://platform.claude.com/docs/en/build-with-claude/claude-platform-on-aws#iam-policies) that API calls also require.

If you set `ANTHROPIC_AWS_API_KEY`, the key takes precedence over SigV4, and the principal that uses it also needs the [`aws-external-anthropic:CallWithBearerToken` action](https://platform.claude.com/docs/en/build-with-claude/claude-platform-on-aws#api-key-authentication). If the key is stale, regenerate it in the AWS Console under **Claude Platform on AWS → API keys**. To fall back to your AWS credentials, unset the variable.

### Requests fail with a missing-workspace error

`ANTHROPIC_AWS_WORKSPACE_ID` is likely unset or empty. Every Claude Platform on AWS request must include the workspace ID. It is not implied by your AWS credentials. Find the ID in your Claude Platform on AWS setup and export it before starting Claude Code.

### Requests still go to `api.anthropic.com`

`CLAUDE_CODE_USE_ANTHROPIC_AWS` is likely unset or set to a value that doesn't parse as truthy. Set it to `1` and run `/status` to confirm the resolved provider. If `CLAUDE_CODE_USE_BEDROCK` or `CLAUDE_CODE_USE_FOUNDRY` is also set, those take precedence over Claude Platform on AWS.

## Additional resources

The Claude Platform on AWS subscription, workspace, and IAM setup that comes before configuring Claude Code is covered in the platform documentation:

* [Claude Platform on AWS overview](https://platform.claude.com/docs/en/build-with-claude/claude-platform-on-aws): subscription, workspace setup, and product reference
* [IAM action reference](https://platform.claude.com/docs/en/api/claude-platform-on-aws-iam-actions): permissions and managed policies