# Configure cloud environments
Source: https://code.claude.com/docs/en/cloud-environments

Configure cloud environments for Claude Code cloud sessions: network access levels, environment variables, setup scripts, and environment caching.

> [!NOTE]
>
> Cloud environments apply to [cloud sessions](/docs/en/claude-code-on-the-web), which are available on Pro, Max, Ultra, and Team plans, and for Enterprise users with [a seat that includes Claude Code](https://support.claude.com/en/articles/11845131-use-claude-code-with-your-team-or-enterprise-plan).

Each [cloud session](/docs/en/claude-code-on-the-web) runs in a cloud environment. You can configure an environment to allow or deny [network access](#access-levels), [set environment variables](#set-environment-variables) for the session, store [network secrets](#add-network-secrets), and run a [setup script](#setup-scripts) before Claude starts working.

The same environments apply wherever you start a cloud session:

* The [Desktop app](/docs/en/desktop)
* The [Claude mobile app](/docs/en/mobile)
* Your browser at [claude.ai/code](https://claude.ai/code)
* The terminal with [`claude --cloud`](/docs/en/claude-code-on-the-web#from-terminal-to-cloud)
* [Cloud scheduled tasks](/docs/en/routines)
* [Claude Tag](https://claude.com/docs/claude-tag/overview)

Each of these surfaces can also route to a [self-hosted environment](/docs/en/self-hosted-environments). [Availability and limitations](/docs/en/self-hosted-environments#availability-and-limitations) covers what a Claude Tag session there needs before it can use [Claude Tag bundles](https://claude.com/docs/claude-tag/concepts/glossary#bundle).

> [!NOTE]
>
> [Remote Control](/docs/en/remote-control) sessions connect the web and mobile interfaces to a session on your own machine, which uses your machine's network and files, not a cloud environment. To choose the environment a Claude Tag channel uses, see [Set the environment a Claude Tag channel uses](#set-the-environment-a-claude-tag-channel-uses).

## The Default environment

If you don't have an environment yet, onboarding sets up the **Default** environment, unless your organization has [turned off personal environments](#if-your-organization-turned-off-personal-environments). How depends on where you onboard:

* **CLI flows**: Claude Code tries to create **Default** for you, for example after `/web-setup` sends your token
* **Web onboarding on Pro, Max, and Ultra**: you get **Default** automatically
* **Web onboarding on Team and Enterprise**: in some organizations, claude.ai/code creates **Default** for you. If you see a **Create your first cloud environment** form instead, keep the form's defaults and click the **Create & finish** button to create the same **Default** environment

**Default** carries no configuration of its own:

* [**Limited** network access](#access-levels): sessions reach package registries and other [allowlisted domains](#default-allowed-domains).
* No other configuration: **Default** defines no environment variables or setup script, so sessions start with just the [pre-installed tools](#installed-tools).

With only **Default** available, every session runs in it. When you have more than one environment, sessions choose one per surface:

* In the Desktop app, the mobile app, and at claude.ai/code, sessions you start yourself use the environment shown in the [selector](#configure-your-environment). An [organization default](#organization-shared-environments) set by an Owner fills the selection when you haven't picked one. Threads in a [project](/docs/en/claude-projects#project-settings-reference) use the environment set in the project's settings instead.
* From the CLI, Claude Code uses your [`/remote-env` pick](#select-an-environment-from-the-cli), or falls back to the Anthropic-hosted environment when your list has one, and otherwise to the first environment in your list that isn't a bridge environment, an entry [Remote Control](/docs/en/remote-control) registers to represent your own machine rather than a cloud environment. For a [self-hosted environment](/docs/en/self-hosted-environments), passing `--environment <environment-id>` with its `ccpool_` ID [when you dispatch a session](/docs/en/self-hosted-environments-testing#run-the-test-loop) overrides the `/remote-env` pick and the fallback for that invocation. Claude Code rejects Anthropic-hosted `env_` IDs passed to the flag, so use `/remote-env` to target those. The flag requires Claude Code v2.1.224 or later.

Configure an environment when the default isn't enough: when Claude needs to reach domains outside the [default allowlist](#default-allowed-domains), needs environment variables set for its sessions, or needs dependencies installed before it starts working.

## Configure your environment

Add, edit, and archive environments from the environment selector under the message box on the screen where you start a new session at [claude.ai/code](https://claude.ai/code). To reach that screen, complete [web onboarding](/docs/en/web-quickstart). For the Desktop app, see [Cloud sessions](/docs/en/desktop#cloud-sessions). Environments you create are personal to your account; [shared environments](#organization-shared-environments) created by an Owner appear in the selector alongside them. See [Installed tools](#installed-tools) for what's available without any configuration.

The selector appears only until you send a new session's first message. To edit the environment of a running cloud session of your own, open the **⋯** menu after the session title at the top, then select **Edit environment**.

**1. Open the environment selector**

On the new-session screen, select the first control in the row under the message box.

**2. Add or edit an environment**

Where the menu lists your environments depends on where the message box is on your screen:

* **In the middle of the window**: open the **Environments** submenu. To find the **Default** environment, type its name in the search field at the top of the first menu
* **Anywhere else**: look under the **Cloud** heading. To see the rest of a long list, select the **More** row

Then add or edit an environment:

* **Add an environment**: select **New environment** to open the **New environment** dialog. Fill in the form and select **Add environment**. Your new session then uses the environment you added.
* **Edit an environment**: hover over the environment's row and select the settings icon that appears on its right to open its dialog.

When you add an environment or edit one of your own, select the dialog's [**Network access**](#network-access), [**Setup script**](#add-a-setup-script), or [**Environment variables**](#set-environment-variables) row to open that setting. After your last change, save with **Add environment** for a new environment or **Save changes** for an existing one. To store an API key outside the session, see [Add network secrets](#add-network-secrets).

### Set up an environment with Claude

To have Claude propose an environment's settings, select the **Set up with Claude** button in the **New environment** dialog and send the prefilled message. To change a personal environment, ask Claude in a cloud session that uses the environment.

For example, this prompt asks for access to a package registry:

```text theme={null}
The build can't reach our package registry. Update this environment so it can.
```

Claude shows its proposal on a card. When you accept the card, you save its settings to the environment. Check them first, including any [setup script](#setup-scripts), which runs as root. Decline the card if it contains a key, token, or password you don't want [Claude's commands to read](#set-environment-variables).

If Claude asks for a key, enter it at claude.ai/code in the form Claude shows, which saves it as a [network secret](#add-network-secrets). Don't paste it into a message.

### Set environment variables

Environment variables use `.env` format, one `KEY=value` pair per line. Plain values don't need quotes, and if you quote a value with a matching pair, the quotes don't become part of the value. Quote a value that spans multiple lines or contains a `#`: in an unquoted value, `#` starts a comment and the rest of the line is dropped.

The following example defines three variables.

```text theme={null}
NODE_ENV=development
LOG_LEVEL=debug
DATABASE_URL=postgres://localhost:5432/myapp
```

A session reads the environment's values into ordinary environment variables that commands Claude runs can read, with exceptions such as these:

* **`OTEL_*` variables**: Claude Code keeps these for its own [telemetry export](/docs/en/monitoring-usage#telemetry-from-cloud-sessions-and-claude-tag)
* **Model provider credentials**: an Anthropic-hosted environment keeps variables such as `ANTHROPIC_API_KEY` from commands

After you edit, add, or remove a variable, an existing session in an Anthropic-hosted environment keeps the values it last read until its VM is restored or rebuilt:

* **Restored**: you send a message after the VM [paused while idle](#time-limits)
* **Rebuilt**: you reopen the session after the paused VM was [reclaimed](/docs/en/claude-code-on-the-web#environment-expired)

To use a new value right away, start a new session or ask Claude to set it on the command it runs, such as `LOG_LEVEL=trace npm test`.

A cloud session also sets some variables itself when it starts. For [`CLAUDE_AUTOCOMPACT_PCT_OVERRIDE`](/docs/en/env-vars), the value the session sets overrides one you add here, so adding that key here has no effect.

Anyone who uses the environment can read the values. In an Anthropic-hosted environment, use a [network secret](#add-network-secrets) instead for a key the agent proxy can attach to a request. The [requests that never get a secret](#requests-that-never-get-the-credential) are listed there.

### Add network secrets

A network secret is an API key or token you store on a cloud environment so Claude can call that API. The key is stored outside the session's VM, and Anthropic's agent proxy adds it to requests for the hosts you list, after each request leaves the VM. Sessions can use the key, and read it if the API repeats it in a response, so save a narrowly scoped key.

Network secrets are available on Pro, Max, Ultra, Team, and Enterprise plans.

#### Requirements

These requirements decide whether you can add a secret and whether the agent proxy can use it once added:

* **Role**: on Team and Enterprise plans, these limits apply if you have the Admin or User role in your claude.ai organization:
  * **Your own environment**: the **Add secret** button opens a [shorter form](#add-a-secret-without-the-role)
  * **A shared environment**: ask an Owner to add the secret. Owners [add and delete its secrets](#add-a-credential) from admin settings
* **Environment type**: an Anthropic-hosted cloud environment. A [self-hosted environment](/docs/en/self-hosted-environments) doesn't have network secrets
* **API reachability**: the API accepts connections from the internet, because requests leave from Anthropic's network
* **Encryption keys**: if your organization uses customer-managed encryption keys, you can't save network secrets

#### Add a secret

You add secrets one at a time. To change a secret's hosts, delete it and add it again.

To add a secret to a [shared environment](#organization-shared-environments), open it for editing from the **Cloud environments** page in [admin settings](https://claude.ai/admin-settings), select its **Network secrets** row, then continue from step 2. If you have the [Admin or User role](#requirements) on a Team or Enterprise plan, follow step 1 on your own environment, then [fill in the shorter form](#add-a-secret-without-the-role).

**1. Open the environment's network secrets**

[Open the environment for editing](#configure-your-environment) at [claude.ai/code](https://claude.ai/code). In the **Edit cloud environment** dialog, select the **Network secrets** row. You see the secrets already on the environment, each with the hosts it applies to.

**2. Add the secret**

Select **Add secret** and fill in the form. Keep the default **Secret type**, **Bearer**, for an API key that travels in a request header, and fill in these fields:

* **Allowed websites**: the API's hosts, such as `api.example.com`. A leading `*.` matches every subdomain
* **Custom headers**: one row for the header that carries the key. The row already has `Authorization` as the **Header name** and `Bearer` as the **Prefix**; paste the key itself as the **Value**. For a header like `X-Api-Key` that takes the bare value, change the name and clear the prefix

For an API that authenticates another way, pick a different **Secret type**. The list is the same one [Claude Tag](https://claude.com/docs/claude-tag/overview), the Slack integration for Team and Enterprise plans, offers for [connections](https://claude.com/docs/claude-tag/admins/add-connections).

**3. Save the secret**

Select **Add**. The secret appears in the list with its hosts, saved without the dialog's **Save changes** button. You can't view the value again after saving.

To confirm the secret works, start a session in the environment and ask Claude to call the API, for example with `curl`. The API answers as if the key were in the request, and the key doesn't appear in the session's environment variables.

If the secrets list marks a secret **Not sent**, the note under it says why and what to do. For a host two secrets share, the agent proxy sends only one of them.

#### Add a secret with the Admin or User role

If you have the [Admin or User role](#requirements) on a Team or Enterprise plan, the **Add secret** form takes one secret for one host.

To add a secret, follow these steps:

1. Select your environment's [**Network secrets** row](#add-a-credential)
2. Select the **Add secret** button
3. Fill in these fields:
   * **Host**: the one host that gets the secret, such as `api.example.com`. The form doesn't accept a `*.` wildcard
   * **Secret type**: **Token** for a key that travels in a request header, or **Username and password**. For a token, paste the key in the **Token** field. For a header other than `Authorization`, such as `X-Api-Key`, change **Header** to its name
4. Select the form's **Add secret** button to save

#### Which requests get the secret

The agent proxy attaches a secret to a request when the request's host matches one you listed on that secret. Sessions can reach those hosts even when the environment's [network access level](#access-levels) wouldn't otherwise allow them, except the [hosts that don't get the secret](#requests-that-never-get-the-credential). The secret applies to the environment's sessions, whoever started them.

With the [unified HIPAA configuration](#network-access-with-the-unified-hipaa-configuration) applied, an Owner has to allow the host first.

> [!NOTE]
>
> To send a secret with a setup script's request, [put `with-network-secrets` before the command](#use-an-api-key-in-a-setup-script).

#### Requests that never get the secret

The agent proxy never attaches a secret you add to these requests:

* **GitHub**: the [GitHub proxy](#github-proxy) authenticates requests to GitHub instead, so you don't need a network secret for it
* **The Anthropic API and public package registries**: `api.anthropic.com`, `registry.npmjs.org`, `jsr.io`, `npm.jsr.io`, `pypi.org`, `files.pythonhosted.org`, `index.crates.io`, and `proxy.golang.org`. If your program calls the Claude API with a Console API key, see [Fix blocked Claude API calls](#call-the-claude-api)
* **Some content delivery networks (CDNs)**: requests that [skip the agent proxy](#network-access)
* **Claude Code's telemetry export**: if your OpenTelemetry collector requires a credential, see [Telemetry from cloud sessions and Claude Tag](/docs/en/monitoring-usage#telemetry-from-cloud-sessions-and-claude-tag)

### Select an environment from the CLI

Run `/remote-env` in your terminal to choose the default environment for cloud sessions you create from the CLI, such as [`claude --cloud`](/docs/en/claude-code-on-the-web#from-terminal-to-cloud). The command opens a picker of your existing environments and saves your choice to the `remote.defaultEnvironmentId` key in your [user settings](/docs/en/settings#where-settings-live), so it applies in every project on your machine until you change it, unless the same key is set at a higher-precedence [settings layer](/docs/en/settings#settings-precedence), such as a repo's project settings.

A [self-hosted environment](/docs/en/self-hosted-environments) ID, which has the form `ccpool_...`, follows a stricter source rule. See [`remote.defaultEnvironmentId`](/docs/en/settings-reference#remote-defaultenvironmentid) for the settings layers Claude Code honors it from.

`/remote-env` only sets the default: it doesn't start a session, and it can't add or edit environments. Manage them from the [environment selector](#configure-your-environment).

### Archive an environment

Before you archive an environment, update what uses it, including:

* **Scheduled tasks**: point [cloud scheduled tasks](/docs/en/routines#edit-and-control-scheduled-tasks) that use the environment at another one, because archiving turns them off.
* **Network secrets**: let running sessions that use the environment's secrets finish, because archiving can end their access. Delete secrets you no longer want, because they can stay stored afterward.
* **CLI default**: if you saved the environment with `/remote-env`, run that command again to pick another one. After you archive it, CLI cloud sessions start in the [fallback environment](#the-default-environment) until you do.

To archive an environment you created, open it for editing, then select **Archive environment** and confirm. An Owner archives a [shared environment](#organization-shared-environments) from the **Cloud environments** page in [admin settings](https://claude.ai/admin-settings). Sessions already running in the environment continue after you archive it.

The environment dialog and the **Cloud environments** page have no option to delete an Anthropic-hosted environment. An Owner can delete a [self-hosted environment](/docs/en/self-hosted-environments) from that page.

### Organization-shared environments

On Team and Enterprise plans, an Owner can create cloud environments that are shared with every member of the organization. The same role manages everything else on the **Cloud environments** admin page, including [self-hosted environments](/docs/en/self-hosted-environments); the Admin role can't open the page. The full list of roles that can open it is the one for [managing server-managed settings](/docs/en/server-managed-settings#access-control).

Shared environments can appear in each member's [environment selector](#configure-your-environment), so a team can standardize on one configuration. Select a shared environment's settings icon there to see a summary of its configuration. The summary is read-only for every member, Owners included.

An Owner makes an environment available to the organization in one of two ways:

* **Create a shared environment**: use the **Cloud environments** page in [admin settings](https://claude.ai/admin-settings), which is also where Owners edit and archive shared environments. Each one has a name, a [network access level](#access-levels), [environment variables](#set-environment-variables) in `.env` format, and a [setup script](#setup-scripts).
* **Share a personal environment**: in the environment selector, open one of your own environments other than **Default** for editing, then share it from the **Who can use it** row. The environment keeps its ID, so sessions and scheduled tasks that already use it aren't affected, and every member can then see it and start sessions in it.

Owners choose the organization's [default environment](#the-default-environment) separately, at [claude.ai/admin-settings/claude-code](https://claude.ai/admin-settings/claude-code).

To let a shared environment's sessions use an API key, add a [network secret](#add-network-secrets) when you edit the environment on the **Cloud environments** page. Don't include secrets in its variables, because members' sessions read them.

### Turn off personal environments

To limit what members can do in cloud sessions, such as which domains their sessions can reach, set those limits on your [shared environments](#organization-shared-environments), then turn off personal environments. A personal environment is an Anthropic-hosted environment that belongs to one person, such as their [**Default** environment](#the-default-environment). Turning them off requires a Team or Enterprise plan and an [Owner role](/docs/en/server-managed-settings#access-control).

While they're off, new sessions, runs of [cloud scheduled tasks](/docs/en/routines), and [project](/docs/en/claude-projects) threads can't start in a personal environment, including an Owner's. A session already running in one can keep going until it's [idle](#time-limits), then can't run commands or reach its files, so ask everyone to push their work first.

**1. Set up an environment for members**

At [**Organization settings > Cloud environments**](https://claude.ai/admin-settings/cloud-environments), add or edit a shared environment. To limit its domains, [select **Limited** and list the domains you allow](#allow-specific-domains). If [self-hosted environments](/docs/en/self-hosted-environments) are available to your organization, you can use one instead.

With the unified HIPAA configuration applied, follow [Allow a domain in a shared environment](#allow-a-domain-in-a-shared-environment), because shared environments don't get the domains you allowed under **Allow network egress**.

**2. Make it your organization's default**

At [**Organization settings > Claude Code**](https://claude.ai/admin-settings/claude-code), select it in the **Default environment** list. You can't turn off personal environments without a default.

**3. Turn off personal environments**

At [**Organization settings > Cloud environments**](https://claude.ai/admin-settings/cloud-environments), turn off the **Allow members to create personal environments** toggle. It can take a few minutes to apply.

[Code Review](/docs/en/code-review), [Cowork](https://claude.com/docs/cowork/overview), and projects with no environment selected can still run in built-in environments that Anthropic manages, instead of your shared ones.

#### If your organization turned off personal environments

If you see "Environments are managed by your organization" or "Your organization doesn't allow sessions in this environment", an Owner may have turned off personal environments. Select a [shared](#organization-shared-environments) or [self-hosted](/docs/en/self-hosted-environments) environment for your new sessions, [scheduled tasks](/docs/en/routines#edit-and-control-scheduled-tasks), and [projects](/docs/en/claude-projects#choose-an-environment-for-threads). In the CLI, use [`/remote-env`](#select-an-environment-from-the-cli). Your personal environments are still saved in [**Settings > Code**](https://claude.ai/settings/claude-code#cloud-environments).

### Set the environment a Claude Tag channel uses

To give a [Claude Tag](https://claude.com/docs/claude-tag/overview) channel a toolchain that isn't [pre-installed](#installed-tools), an Owner can create a [shared environment](#organization-shared-environments) whose [setup script](#setup-scripts) installs it.

Point the channel at an environment in one of two ways:

* Set a shared or self-hosted environment as the organization's [default environment](#the-default-environment) at [claude.ai/admin-settings/claude-code](https://claude.ai/admin-settings/claude-code).
* [Pin one to a channel](https://claude.com/docs/claude-tag/admins/troubleshooting#channel-sessions-use-the-wrong-environment-or-can%E2%80%99t-find-one) in the Claude Tag admin settings.

## Network access

Each environment sets one network access level, which controls the outbound connections its sessions can make. A new environment starts at **Limited** with **Allow package managers** checked, so its sessions reach package registries and other [allowlisted domains](#default-allowed-domains). If your organization has the unified HIPAA configuration applied, read [Network access with the unified HIPAA configuration](#network-access-with-the-unified-hipaa-configuration) first.

To change an environment's network access, [open it for editing](#configure-your-environment) and use the **Network access** selector in the dialog. A [shared environment](#organization-shared-environments) opens read-only there, so an Owner changes its network access from the **Cloud environments** page in [admin settings](https://claude.ai/admin-settings) instead. The control that opens the selector appears on the app surfaces listed under [The Default environment](#the-default-environment) and in the [cloud scheduled task editor](/docs/en/routines#environments-and-network-access).

> [!NOTE]
>
> In your own environments, the MCP connectors you enable work without adding their hosts to the **Allowed domains** field, because connector traffic travels through Anthropic's servers. Turn off any connector you don't need to limit which tools Claude can reach.
>
> In a [shared environment](#organization-shared-environments) set to **None**, or ever saved at **Limited** with the **Allow package managers** checkbox cleared, sessions can start without the connectors whose hosts aren't listed. To keep a connector that a member enables on a session or scheduled task, an Owner selects **Limited** and adds its server URL's host to the **Allowed domains** field. Sessions that start afterward get the connector.

When you change an Anthropic-hosted environment's network access, existing sessions follow the new setting within about a minute for requests that commands such as `curl` send through the [agent proxy](#add-network-secrets). If a request is still blocked after that, start a new session.

Requests to some package registries, such as npm and PyPI, and to some content delivery networks (CDNs) skip the agent proxy. If you remove access to one of these hosts, existing sessions might still reach it.

### Access levels

The **Network access** field in the [environment dialog](#configure-your-environment) takes one of three levels:

| Level | Outbound connections |
| :- | :- |
| **None** | No outbound network access through the session's network |
| **Limited** | The [default allowlist](#default-allowed-domains) of package registries, GitHub, and cloud SDKs while **Allow package managers** is checked, plus any [domains you list](#allow-specific-domains). See [what a blocked request looks like](/docs/en/errors#host-not-allowed-in-a-cloud-session). |
| **Full** | Any domain |

Whichever level you pick, sessions can still reach these, because each one takes a path that doesn't go through the session's network allowlist:

* GitHub, through its [separate proxy](#github-proxy)
* [MCP connectors](#network-access) you enable in your own environments, through Anthropic's servers
* The hosts you listed on the environment's [network secrets](#add-network-secrets), except the [hosts that never get the secret](#requests-that-never-get-the-credential)
  * With the [unified HIPAA configuration](#network-access-with-the-unified-hipaa-configuration) applied, an Owner has to allow the host first
* Outside the unified HIPAA configuration, domains that your organization allows in the **Everywhere** settings at [**Organization settings > Claude Tag**](https://claude.ai/admin-settings/claude-tag), through the [agent proxy](#add-network-secrets)
* The Anthropic API, for Claude Code's own requests, even at **None**, as noted under [Security and isolation](/docs/en/claude-code-on-the-web#security-and-isolation)
* The Anthropic API, for calls your code makes, except the [blocked calls](#call-the-claude-api)

An environment saved as **Trusted** or **Custom** keeps reaching the same hosts and opens this way:

* **Saved as Trusted**: opens as **Limited** with **Allow package managers** checked
* **Saved as Custom**: opens as **Limited** with its **Allowed domains** list and **Allow package managers** as you set them, or as **Full** if the list contained a bare `*`

### Allow specific domains

With the unified HIPAA configuration applied, follow [Network access with the unified HIPAA configuration](#network-access-with-the-unified-hipaa-configuration) instead.

To allow domains that aren't in the [default allowlist](#default-allowed-domains), select **Limited** in the environment's **Network access** selector, then list one domain per line in the **Allowed domains** field. A leading `*.` matches every subdomain. This example allows three hosts an internal project might need.

```text theme={null}
api.example.com
*.internal.example.com
registry.example.com
```

While the **Allow package managers** checkbox is checked, sessions in this environment reach the [default allowlist](#default-allowed-domains) as well as the domains you list. Clear the checkbox to exclude the default allowlist. In a shared environment, clearing it [can also drop connectors](#network-access). Checking it again may not bring them back. See [Access levels](#access-levels) for the traffic that doesn't go through this allowlist.

If your organization uses [artifacts](/docs/en/artifacts#availability), you don't need `*.frame.claudeusercontent.com` in the list for sessions to read them. When the list leaves that host out, Claude Code reads artifact content through the session's connection to Anthropic instead. Keep the host in an allowlist in two situations:

* **Sessions in this environment open another organization's public artifacts**: Claude Code fetches those from the host directly, so add it to this list.
* **You're configuring the local CLI or a self-hosted runner**: keep the host in that allowlist. See [network access requirements](/docs/en/network-config#network-access-requirements) and the self-hosted [network requirements](/docs/en/self-hosted-environments-deploy#network-requirements).

Outside the [unified HIPAA configuration](#network-access-with-the-unified-hipaa-configuration), each environment has its own allowed-domains list. No [server-managed setting](/docs/en/server-managed-settings) adds domains to that list. To give a team one standard list, an Owner can create an [organization-shared environment](#organization-shared-environments) with **Limited** network access and that list.

To stop members from using their own lists, an Owner can [turn off personal environments](#turn-off-personal-environments).

### Network access with the unified HIPAA configuration

If your organization has the [unified HIPAA configuration](/docs/en/hipaa-setup#cloud-sessions-and-remote-control-under-the-hipaa-configuration) applied and a cloud session [can't reach a domain](/docs/en/errors#host-not-allowed-in-a-cloud-session), such as a package registry, ask an Owner to allow it. Send the Owner the domain, the environment your sessions run in, and the procedure below that matches it.

To check whether the configuration is applied, open the [environment dialog](#configure-your-environment) for **Default** or another personal environment and select **Network access**. It's applied if the dialog shows "Your organization's policy sets which domains cloud sessions can reach."

#### Allow a domain for personal environments

With the unified HIPAA configuration applied, an Owner does the first two steps and the developer does the third, for sessions in **Default** and in members' other personal environments:

**1. Turn on network egress**

Go to [**Organization settings > Capabilities**](https://claude.ai/admin-settings/capabilities), turn on the **Allow network egress** toggle, and accept the notice if one appears. Code execution in chat and Cowork can also reach the domains you allow under it.

Values saved earlier apply again as soon as the toggle is on, so check the rows in the next step right away, and change any values you no longer want.

**2. Allow the domains**

Set the rows that appear under the **Allow network egress** toggle:

* **Domain allowlist**: select **Package managers only** to allow the npm, Yarn, PyPI, and crates.io registries and a few other hosts, such as Ubuntu's package archives and `raw.githubusercontent.com`. Sessions don't get the whole [default allowlist](#default-allowed-domains). Select **None** to allow only the hosts listed under **Additional allowed domains**.
* **Additional allowed domains**: add each other host by its exact name, such as `registry.example.com`. Cloud sessions skip wildcard entries such as `*.example.com` and internal names such as those that end in `.internal` or `.local`.

While **Domain allowlist** is set to **All domains**, cloud sessions can't reach any domain you allow here, so select **Package managers only** or **None**. Accept the notice if one appears after a change.

**3. Select Limited and start a new session**

In your environment's dialog, select **Limited** in the **Network access** selector, which stays active. Then save and start a new session. **Full** can't be saved, and an Owner still has to allow the host of a [network secret](#add-network-secrets) before sessions can reach it.

#### Allow a domain in a shared environment

Sessions in a [shared environment](#organization-shared-environments) don't get the domains allowed for personal environments. To allow a domain for sessions in one shared environment with the unified HIPAA configuration applied, an Owner follows these steps:

**1. Select Limited in the shared environment**

Go to the **Cloud environments** page in [admin settings](https://claude.ai/admin-settings) and open the environment for editing. Select **Limited** under **Network access**. Leave **Allow network egress** at **Organization settings > Capabilities** as it is.

**2. Allow the domains**

Use either or both of the fields that appear under **Limited**:

* **Allow package managers**: check it to allow the npm, Yarn, PyPI, and crates.io registries and a few other hosts, such as Ubuntu's package archives and `raw.githubusercontent.com`. Sessions don't get the whole [default allowlist](#default-allowed-domains).
* **Allowed domains**: add each other host by its exact name.

**3. Save the environment**

Save the environment and accept the notice if one appears. If everything was already set, save anyway, because sessions get none of its domains until an Owner saves it with the unified HIPAA configuration applied.

After the Owner saves, the developer starts a new session in the shared environment.

### Fix blocked Claude API calls

Starting the week of December 14, 2026, some Claude API calls your code makes with another organization's credential fail in Anthropic-hosted sessions with **None** or **Limited** [network access](#access-levels). Your Claude Console API keys count as another organization's, because sessions run in your claude.ai organization.

[Blocked calls](https://platform.claude.com/docs/en/managed-agents/limited-sandbox-api-calls/rejected-calls) include Messages, Files, and [Managed Agents](https://platform.claude.com/docs/en/managed-agents/overview) requests, and [scheduled task triggers](/docs/en/routines#trigger-a-scheduled-task).

> [!NOTE]
>
> From January 13, 2027 UTC, blocked calls also include Admin, Analytics, and Compliance API requests.

With an API key, most blocked calls return HTTP 403 with this message:

```text theme={null}
Access restricted by network policy. Contact IT Administrator.
```

File uploads and downloads return HTTP 404. Some Managed Agents errors start with `Requests sent from a sandbox with restricted network access` or `The organization that sent this request is not allowed from this sandbox`.

To keep using a Console API key, run your program on your machine, in CI, or on your servers. If it has to run in the session, see [Allow API keys from other organizations](#allow-keys-from-other-organizations) instead.

After you move the program, remove the key from these places so sessions stop using it:

* The environment's [variables](#set-environment-variables) and [setup script](#setup-scripts). For a [shared environment](#organization-shared-environments), ask an Owner.
* The prompts of your [cloud scheduled tasks](/docs/en/routines)
* The `.env` files and repositories that sessions use

#### Allow API keys from other organizations

To use your Console API keys in cloud sessions, allow your Claude Console organization or every organization on your plan's **Capabilities** page:

* **Pro, Max, and Ultra**: go to [**Settings > Capabilities**](https://claude.ai/settings/capabilities)
* **Team and Enterprise**: ask an Owner to make the change at [**Organization settings > Capabilities**](https://claude.ai/admin-settings/capabilities)

Run your program outside the session if the **Capabilities** page doesn't let you allow organizations, or if the calls still fail.

If your program creates or changes [Managed Agents](https://platform.claude.com/docs/en/managed-agents/overview) resources, run it outside the session. Many of those requests, such as ones that send session events or run a deployment, fail whichever organizations you allow.

##### Allow keys from specific organizations

If the **Capabilities** page shows the **Trusted organizations for sandboxes** list, use it to allow keys from only the organizations you name. The list also covers Cowork cloud sessions, Claude Tag, and code execution in Claude chats.

> [!WARNING]
>
> Add only organizations you trust, because malicious code in a sandbox could send data to them.

To allow your Console organization, follow these steps:

1. Add your Console organization to the **Trusted organizations for sandboxes** list.
2. If the **Allow API keys and sign-ins from any organization** setting is on, turn it off and wait about 15 minutes.
   * Sessions that start or resume before then can keep using unlisted organizations' keys until they stop.
3. Start a new session to apply the list.

Send [scheduled task triggers](/docs/en/routines#trigger-a-scheduled-task) from outside the session, because they stay blocked for listed organizations.

##### Allow keys from every organization

To use any organization's keys in cloud sessions, turn on the **Allow API keys and sign-ins from any organization** setting for the claude.ai organization that runs your sessions.

> [!WARNING]
>
> Turning on this setting isn't recommended, because everyone in the organization loses the security protection that blocks other organizations' credentials. Affected products include:
>
> * Claude Code cloud sessions and cloud scheduled tasks
> * [Cowork](https://claude.com/docs/cowork/overview) cloud sessions that a person, a schedule, or a trigger starts
> * [Claude Tag](https://claude.com/docs/claude-tag/overview) in Slack
> * Code execution in Claude chats

After you turn on the setting, wait about 15 minutes for it to take effect, then start a new session.

Turning the setting off also takes about 15 minutes. Sessions that start or resume before then can keep using other organizations' keys until they [stop](/docs/en/claude-code-on-the-web#environment-expired).

### Fix a Go module that fails to download

If your Anthropic-hosted environment has **Limited** network access, `go get` can fail for a module on a less common host, such as `go.example.com/mylib`. You might see errors such as:

* `unrecognized import path`
* `The egress proxy does not look this Go module up`

To fix these errors, have Go skip the Go module proxy. Add the module's host, such as `go.example.com`, to the [**Allowed domains** field](#allow-specific-domains) and to Go's `GOPRIVATE` variable. Go skips `sum.golang.org` verification for hosts in `GOPRIVATE`, so add only hosts you trust.

To set `GOPRIVATE`, add this line with the module's host to the [setup script](#setup-scripts), above any line that downloads modules:

```bash theme={null}
go env -w GOPRIVATE=go.example.com
```

Separate multiple hosts with commas. If you set `GOPRIVATE` in your [environment variables](#set-environment-variables), add the hosts there too, because the environment variable overrides the setup script's value.

If the module's code is on another host, add that host to the **Allowed domains** field too. Start a new session to run the updated script, then retry the download.

### GitHub proxy

In Anthropic-hosted environments, all GitHub operations go through a dedicated proxy that keeps your real GitHub credentials outside the session's VM, independent of the environment's [access level](#access-levels). Sessions in a self-hosted environment authenticate git operations with credentials your deployment provides; [Configure git](/docs/en/self-hosted-environments-deploy#configure-git) covers the options, including per-session minted credentials and an opt-in to this same proxy. The proxy provides:

* **Git credentials**: the git client inside the VM uses a scoped credential, which the proxy verifies and swaps for your actual GitHub token.
* **API requests**: requests from the built-in GitHub tools, and from `gh` under the [`proxy-injected` placeholder](#work-with-github-issues-and-pull-requests), go out with your real credentials substituted.
* **Push restrictions**: the proxy rejects branch deletions and pushes of anything other than a branch, such as a tag. It doesn't limit which branches a push can update. To do that, use branch protection rules or rulesets on GitHub.
* **Repository scope**: the proxy serves GitHub API requests for the repositories attached to the session. An API request for another repository gets a 403 whose message starts with `GitHub access to` and contains `is not enabled for this session`. A source archive you fetch over a `github.com/{owner}/{repo}/archive/` or `codeload.github.com` URL gets that same 403 when the repository isn't attached, even a public one.
* **GraphQL restrictions**: the proxy rejects requests to GitHub's GraphQL endpoint with a 403 whose message starts with `GitHub GraphQL is not available from Claude Code sessions` and names the REST fallback, `gh api repos/{owner}/{repo}/...`. `gh` subcommands that use GraphQL, such as `gh pr` and `gh issue`, get the same 403. The restriction applies to every request through the proxy regardless of the credentials you supply, so a `GH_TOKEN` you set gets the same 403. Claude can't reach GitHub APIs that exist only in GraphQL, such as Projects v2, through the proxy.

Committed files from public repositories arrive through `raw.githubusercontent.com`, which the [security proxy](#security-proxy) handles instead. That domain is on the [default allowlist](#default-allowed-domains), so those files stay reachable as long as the environment's [network access](#access-levels) allows that list.

### Security proxy

Cloud sessions in Anthropic-hosted environments run behind an HTTP/HTTPS network proxy for security and abuse prevention purposes. In a [self-hosted environment](/docs/en/self-hosted-environments-deploy#default-deny-egress), outbound traffic leaves through your own network boundary instead. Outbound internet traffic from an Anthropic-hosted session's VM passes through this proxy, which provides:

* Protection against malicious requests
* Rate limiting and abuse prevention

You can fix these connection errors in an Anthropic-hosted session:

* If `curl` reports `CONNECT tunnel failed, response 403` or Chrome reports `net::ERR_TUNNEL_CONNECTION_FAILED`, check that [network access](#network-access) allows the host.
* If a preinstalled tool such as `curl` reports `handshake failure`, the server it connects to might offer only outdated encryption. Ask whoever runs the server to [check and update it](https://claude.com/docs/third-party/claude-desktop/older-servers#check-an-https-server).

If you see an AWS or Google Cloud variable such as `AWS_ACCESS_KEY_ID` set to `proxy-injected`, the session set it as a placeholder. For real credentials, see [Add network secrets](#add-network-secrets).

## What's available in cloud sessions

In Anthropic-hosted environments, each session gets a fresh virtual machine (VM) running Ubuntu 24.04 on x86_64, regardless of your own operating system and CPU architecture, with your repository cloned and common toolchains pre-installed. When a dependency provides precompiled binaries, such as Ruby gems with native extensions or prebuilt Python wheels, use its x86_64 Linux build to match the VM. This section covers the Anthropic-hosted defaults, the built-in GitHub tools, how to [run tests and services](#run-tests-start-services-and-add-packages), the [resource limits](#resource-limits) each VM gets, and the [time limits](#time-limits) on long-running work.

> [!NOTE]
>
> Sessions your organization routes to a [self-hosted environment](/docs/en/self-hosted-environments) run on your own runners instead, with the tools your runner image provides.

### What carries over from your setup

> [!NOTE]
>
> A cloud thread in a [project](/docs/en/claude-projects) loads less of the repository configuration in this table. It starts without `.mcp.json` servers or `.claude/settings.json` hooks and permission rules, and it can skip skills, agents, and commands. See [What threads pick up from your repositories](/docs/en/claude-projects#what-threads-pick-up-from-your-repositories).
>
> [PR Steward](/docs/en/pr-steward-pull-requests#save-pr-steward-instructions-for-everyone-in-a-repository) sessions and [Approvals classifier runs](/docs/en/approvals-classifiers#what-a-classifier-run-can-read-and-change) load less of it too.

Cloud sessions start from a fresh clone of your repository.

This table shows which parts of your setup are available in a cloud session:

| | Available in cloud sessions | Why |
| :- | :- | :- |
| Your repo's `CLAUDE.md` | Yes | Part of the clone |
| Your repo's `.claude/settings.json` hooks, plus `deny` and `ask` permission rules | Yes, if the session started with one repository and none was added since, except in [Claude Tag](https://claude.com/docs/claude-tag/overview) sessions and [the sessions that load less](#what-carries-over-from-your-setup) | Part of the clone. For a session with several repositories, see [which settings it reads](/docs/en/settings#settings-in-cloud-sessions) |
| Your repo's `.claude/settings.json` `allow` rules and [`additionalDirectories`](/docs/en/settings-reference#permissions-additionaldirectories) | No, in an Anthropic-hosted environment | These need [workspace trust](/docs/en/permissions#project-allow-rules-and-workspace-trust), which the session starts without |
| Your repo's `.mcp.json` MCP servers | Yes, if the session started with one repository and none was added since, except in Claude Tag sessions and [the sessions that load less](#what-carries-over-from-your-setup) | Part of the clone, found from the session's working directory. For a self-hosted environment, see [which repository's settings apply](/docs/en/self-hosted-environments-configuration#repository-settings-in-sessions-with-several-repositories) |
| Your repo's `.claude/rules/` | Yes | Part of the clone |
| Your repo's `.claude/skills/`, `.claude/agents/`, `.claude/commands/` | Yes | Part of the clone |
| Marketplaces declared in your repo's `.claude/settings.json` | No, in an Anthropic-hosted environment | The session doesn't add the marketplaces a repository lists under [`extraKnownMarketplaces`](/docs/en/settings-reference#extraknownmarketplaces). For a self-hosted environment, see [which repository's settings apply](/docs/en/self-hosted-environments-configuration#repository-settings-in-sessions-with-several-repositories) |
| Your organization's [server-managed settings](/docs/en/server-managed-settings) | Yes, except in [Claude Tag](https://claude.com/docs/claude-tag/overview) sessions and on a self-hosted runner that [uses Amazon Bedrock or Google Cloud's Agent Platform](/docs/en/self-hosted-environments-configuration#what-differs-from-sessions-on-the-anthropic-api) | Fetched from Anthropic's servers when the session starts. See [Surface coverage](/docs/en/model-config#surface-coverage) for how `availableModels` is enforced in cloud sessions. Settings deployed to your device through MDM or managed settings files don't reach the cloud environment. In a [self-hosted environment](/docs/en/self-hosted-environments), sessions also read the managed settings file in the runner image, per [how Claude Code combines managed sources](/docs/en/managed-settings#how-claude-code-combines-managed-sources) |
| Your user `~/.claude/CLAUDE.md` | No | Lives on your machine, not in the repo. See [Add personal preferences without committing to the repo](#add-personal-preferences-without-committing-to-the-repo) |
| Your user `~/.claude/skills/`, `~/.claude/agents/`, `~/.claude/commands/` | No | Live on your machine, not in the repo. Commit them to the repo's `.claude/` directory instead. Cloud sessions automatically load [skills you enable on claude.ai](/docs/en/skills#skills-in-cowork-and-cloud-sessions) |
| Plugins enabled only in your user settings | No | User-scoped `enabledPlugins` lives in `~/.claude/settings.json` on your machine. To use one, see the **Cloud session** tab under [Install a plugin](/docs/en/plugins/install#install-a-plugin) |
| MCP servers you added with `claude mcp add` at the default local scope or the user scope | No | At those scopes, the command writes to `~/.claude.json` on your machine. Run `claude mcp add --scope project` from the repository root to write the repo's [`.mcp.json`](/docs/en/mcp#project-scope), and commit that file |
| Proxy and TLS variables in your repo's `.claude/settings.json` `env` block, such as `NODE_EXTRA_CA_CERTS` and the [mTLS client certificate variables](/docs/en/network-config#mtls-authentication) | No, in an Anthropic-hosted environment | The hosting environment manages the session's API connection, so Claude Code ignores these keys |
| API keys and tokens for services Claude calls | In an Anthropic-hosted environment, as [network secrets](#add-network-secrets) | You add the key once on the environment and the agent proxy attaches it to requests for the hosts you list. A key the agent proxy [can't attach](#requests-that-never-get-the-credential) stays in an environment variable |
| Interactive auth like AWS SSO | No | Not supported. SSO requires browser-based login that can't run in a cloud session |

To make your own configuration available in cloud sessions, commit it to the repo.

Anyone who uses the environment can read its environment variables and setup script. The dialog's note under **Environment variables** says so and warns against putting secrets there. In an Anthropic-hosted environment, store a key the agent proxy can attach as a [network secret](#add-network-secrets) instead.

#### Add personal preferences without committing to the repo

In an Anthropic-hosted environment, add a [setup script](#setup-scripts) that writes `~/.claude/CLAUDE.md` for preferences you'd rather not put in a shared repository. Claude Code loads that file as [user instructions](/docs/en/memory#choose-where-to-put-claude-md-files) in the session. This example sets a commit-message preference:

```bash theme={null}
#!/bin/bash
mkdir -p ~/.claude
cat > ~/.claude/CLAUDE.md <<'EOF'
Use conventional commit messages.
EOF
```

Put the script on one of your own environments rather than a [shared one](#organization-shared-environments).

Run `/context` in your next cloud session and confirm `/root/.claude/CLAUDE.md` appears under **Memory files**.

### Installed tools

Cloud sessions come with common language runtimes, build tools, and databases pre-installed. The table below summarizes what's included by category.

| Category | Included |
| :- | :- |
| **Python** | Python 3.x with pip, poetry, uv, black, mypy, pytest, ruff, and data packages such as pandas, SciPy, matplotlib, and scikit-learn |
| **Node.js** | 22 (default) and 24, with npm, yarn, pnpm, bun¹, eslint, prettier, chromedriver. To use 24, put `/opt/node24/bin` first on `PATH` in the same command as `node` |
| **Ruby** | 3.1, 3.2, 3.3 with gem, bundler, rbenv |
| **PHP** | 8.3 with Composer |
| **Java** | OpenJDK 21 with Maven and Gradle |
| **Go** | Go with module support |
| **Rust** | rustc and cargo |
| **C/C++** | GCC, Clang, cmake, ninja, conan |
| **Docker** | docker, dockerd, docker compose |
| **Databases** | PostgreSQL 16, Redis 7.0 |
| **Browser** | Chrome for Testing at `/usr/bin/google-chrome`, with the `CHROME_PATH` environment variable set to that path |
| **Utilities** | git, gh, jq, yq, ripgrep, tmux, vim, nano |

¹ Bun is installed but has known [proxy compatibility issues](#install-dependencies-with-a-sessionstart-hook) for package fetching.

To get the versions of most of the tools in this table, ask Claude to run `check-tools` in a cloud session. It's a shell command installed on the session VM, not a command you type with `/`; you ask Claude because [Claude runs all VM commands for you](#run-tests-start-services-and-add-packages). For a tool it doesn't report, such as Ruby, PHP, bun, PostgreSQL, or Redis, ask Claude to run the tool's own version command, for example `psql --version`.

Toolchains outside this list, such as the .NET SDK, aren't pre-installed even when their package registries are on the [default allowlist](#default-allowed-domains). Install them with a [setup script](#setup-scripts).

### Work with GitHub issues and pull requests

Cloud sessions include built-in GitHub tools that let Claude read issues, list pull requests, fetch diffs, and post comments without any setup. These tools authenticate through the [GitHub proxy](#github-proxy) using whichever method you configured under [GitHub authentication options](/docs/en/claude-code-on-the-web#github-authentication-options), so your token never enters the container.

You can set `GH_TOKEN` or `GITHUB_TOKEN` yourself in [environment settings](#set-environment-variables), or leave both unset and let the [GitHub proxy](#github-proxy) authenticate for you:

* If you set a token, it passes through to the container unchanged, so your scripts and GitHub's [`gh` CLI](https://cli.github.com) use it directly.
* If you set neither and the [GitHub proxy](#github-proxy) is handling authentication for your session, both variables read as the placeholder string `proxy-injected` in the commands Claude runs, and the proxy substitutes your real credentials on outbound GitHub requests. `gh api` calls for attached repositories work without a token of your own, but a script that reads `GITHUB_TOKEN` directly gets the placeholder, not a usable token.

A token you set is an ordinary environment variable, so anyone who uses the environment can read it; the proxy path keeps the credential out of the environment configuration and the session VM.

To check which case applies to your session, ask Claude to run `echo $GH_TOKEN`.

GitHub's [`gh` CLI](https://cli.github.com) is pre-installed. If you need a GitHub operation the built-in tools don't cover, ask Claude to call the REST API with `gh api`. `gh` subcommands that use the REST API, such as `gh workflow list`, work too. The proxy [rejects subcommands that use GraphQL](#github-proxy), such as `gh pr` and `gh issue`. `gh` reads `GH_TOKEN` automatically, so you don't need to run `gh auth login`.

### Link output back to the session

Each cloud session has a transcript URL on claude.ai, and the session can read its own ID from the `CLAUDE_CODE_REMOTE_SESSION_ID` environment variable. Use this to put a traceable link in PR bodies, commit messages, Slack posts, or generated reports so a reviewer can open the run that produced them.

Claude Code instructs Claude to add a `Claude-Session: <url>` git trailer to commits in a cloud session. To turn off that trailer instruction, set [`attribution.sessionUrl`](/docs/en/settings-reference#attribution-sessionurl) to `false` in a [settings file the session reads](/docs/en/settings#settings-in-cloud-sessions).

To include the session link in something other than a commit or PR, such as a Slack message Claude posts or a report file it writes, have Claude run the following command and use its output. The command converts the `cse_` prefix in the environment variable's value to the `session_` prefix that the transcript URL expects:

```bash theme={null}
echo "https://claude.ai/code/${CLAUDE_CODE_REMOTE_SESSION_ID/#cse_/session_}"
```

### Run tests, start services, and add packages

Ask Claude to run tests or start services in the session's VM.

#### Run tests

To run tests, ask Claude in your prompt, like "fix the failing tests in `tests/`" or "run pytest after each change." Test runners that come with the [pre-installed toolchains](#installed-tools), like pytest and cargo test, work without additional setup.

#### Start services

PostgreSQL and Redis are pre-installed but not running by default. Ask Claude to start whichever you need; the commands it runs are:

```bash theme={null}
service postgresql start
```

```bash theme={null}
service redis-server start
```

Docker is available for running containerized services. Ask Claude to run `docker compose up` to start your project's services. Network access to pull images follows your environment's [access level](#access-levels), and the [default allowlist](#default-allowed-domains) includes Docker Hub and other common registries.

If your images are large or slow to pull, add `docker compose pull` or `docker compose build` to your [setup script](#setup-scripts). The [environment cache](#environment-caching) keeps the pulled images, so each new session has them on disk. The cache stores files only, not running processes, so Claude still starts the containers each session.

#### Add packages

To add packages that aren't pre-installed, use a [setup script](#setup-scripts). You can also ask Claude to install packages mid-session, but those installs don't carry over to other sessions.

### Resource limits

Cloud sessions in Anthropic-hosted environments run with approximate resource ceilings that may change over time:

* 4 vCPUs
* 16 GB of RAM
* 30 GB of disk

The VM may stop tasks that need significantly more memory, such as large build jobs or memory-intensive tests. For workloads beyond these limits, use [Remote Control](/docs/en/remote-control) to run Claude Code on your own hardware, or run cloud sessions in a [self-hosted environment](/docs/en/self-hosted-environments) on compute your organization operates.

### Time limits

In Anthropic-hosted environments, these time limits apply to long-running work in a cloud session, such as a build, an install, or a test run. Each entry links to the section that defines the limit.

* **Commands Claude runs**: a cloud environment doesn't set its own command timeout, so the Bash tool's defaults apply. Claude waits 2 minutes for a foreground command by default and can ask for up to 10 minutes.

  When a command reaches its [timeout](/docs/en/tools-reference#timeout-and-output-limits), Claude Code can [move it to the background](/docs/en/tools-reference#foreground-commands-that-move-to-the-background). A command moved this way can keep running until Claude Code stops it at its [background time limit](/docs/en/tools-reference#time-limit-for-background-commands). Setting `BASH_DEFAULT_TIMEOUT_MS` above `1800000` milliseconds lengthens that limit as well as the foreground default.
* **SessionStart hooks**: Claude Code cancels a `command` hook after 600 seconds unless you set [`timeout`](/docs/en/hooks#common-fields), in seconds, on the hook entry. Claude Code doesn't enforce the timeout on a hook you run with [`async: true`](/docs/en/hooks#run-hooks-in-the-background).
* **Setup script**: a script that takes longer than roughly five minutes isn't cached. [Script requirements](#script-requirements) covers how to stay under that.
* **Idle sessions**: after a few minutes without activity, a session's VM pauses with its files saved, and a paused VM can later be reclaimed. [Set environment variables](#set-environment-variables) describes what a session picks up in each case, and [Environment expired](/docs/en/claude-code-on-the-web#environment-expired) covers how to reopen a session whose VM was reclaimed. A paused VM in a personal environment can't restart if your organization [turned off personal environments](#turn-off-personal-environments).

To raise the command timeouts for an environment's sessions, add [`BASH_DEFAULT_TIMEOUT_MS` and `BASH_MAX_TIMEOUT_MS`](/docs/en/env-vars#variables) to its [environment variables](#set-environment-variables). Both take milliseconds. For example, `BASH_DEFAULT_TIMEOUT_MS=600000` makes 10 minutes the default.

## Setup scripts

A setup script is a Bash script that runs when a new cloud session starts, before Claude Code launches. Use setup scripts to install dependencies, configure tools, or fetch anything the session needs that isn't pre-installed.

Scripts run as root on Ubuntu 24.04, so `apt install` and most language package managers work.

### Add a setup script

To add a setup script to your own environment, you can type or paste it, or load a text file such as `setup.sh`. [Add or edit the environment](#configure-your-environment) and select the **Setup script** row. Enter the script in the box that opens, or select **Choose file** to replace the box's contents with the text of a file up to 64 KB. Then select **Add environment** or **Save changes**.

This example installs [ShellCheck](https://www.shellcheck.net/), which isn't pre-installed.

```bash theme={null}
#!/bin/bash
apt update && apt install -y shellcheck
```

### Script requirements

A setup script has four constraints to write around:

* **Exit zero**: if the script exits non-zero, the session [fails to start](/docs/en/web-quickstart#setup-script-failed) or starts without whatever the script failed to install. Append `|| true` to non-critical commands so an intermittent install failure doesn't fail the script.
* **Finish within five minutes**: keep the script's total runtime under roughly five minutes so the [environment cache](#environment-caching) can build. When setup takes longer than that, the environment isn't cached. Run independent installs in parallel with `&` and `wait`, and move any single download that won't fit into a [SessionStart hook](#setup-scripts-vs-sessionstart-hooks) that launches it in the background. If new sessions stall or fail during setup, see [New sessions hang or time out during setup](/docs/en/web-quickstart#new-sessions-hang-or-time-out-during-setup).
* **Network access for installs**: package installs need to reach registries. The default **Limited** level with **Allow package managers** checked covers [common package registries](#default-allowed-domains) including npm, PyPI, RubyGems, and crates.io. With **None** network access, registry installs that don't [use a network secret](#use-an-api-key-in-a-setup-script) fail.
* **The environment's variables aren't set yet**: the script runs before the session sets the environment's [environment variables](#set-environment-variables). Set any value the script needs in the script itself. For an API key or token, first check whether you can [use a network secret](#use-an-api-key-in-a-setup-script).

### Use an API key in a setup script

If a setup script command needs an API key or token, [add a network secret](#add-network-secrets) for the host it calls and put `with-network-secrets` before the command. If the command honors `HTTPS_PROXY`, as `npm` and `curl` do, its HTTPS requests to that host get the secret. Some hosts, such as `registry.npmjs.org`, [don't get a secret](#requests-that-never-get-the-credential).

> [!WARNING]
>
> The command and the programs it starts, such as a package's install scripts, can make requests with any of the environment's network secrets and with the session's [GitHub access](#github-proxy).

This script installs a tool from a company's own registry, using the secret saved for `npm.example.com`. Some sessions start without `with-network-secrets`, so the script checks for it first:

```bash theme={null}
#!/bin/bash
if command -v with-network-secrets; then
  with-network-secrets npm install -g @example/cli --registry https://npm.example.com
fi
```

If the script skipped the install, ask Claude to try the install command in the session, without `with-network-secrets`.

When your script contains `with-network-secrets`, new sessions can start more slowly, because they can [run the script again](#environment-caching).

### Environment caching

The setup script runs the first time you start a session in an environment. When setup completes within [roughly five minutes](#script-requirements), Anthropic snapshots the filesystem and reuses that snapshot as the starting point for later sessions. New sessions start with your dependencies, tools, and Docker images already on disk, and skip the setup script step. This keeps startup fast even when the script installs large toolchains or pulls container images. If setup takes longer than roughly five minutes, the environment isn't cached.

> [!NOTE]
>
> If your script contains [`with-network-secrets`](#use-an-api-key-in-a-setup-script), the script can run again in each new session.

The cache is a filesystem snapshot, so it keeps what the setup script writes to disk and loses anything that was only running. Packages you install, Docker images you pull, and files you write all carry over. A database the script started, a `docker compose up` stack, or any other background process doesn't; start those per session by asking Claude or with a [SessionStart hook](#setup-scripts-vs-sessionstart-hooks).

The setup script runs again to rebuild the cache, for example when:

* You change the environment's setup script or allowed network hosts
* The cache expires, after roughly two days

In an Anthropic-hosted environment, the setup script doesn't run when a session's VM is [restored after being idle](#set-environment-variables). A change to the script reaches an existing hosted session only when its VM was [reclaimed](/docs/en/claude-code-on-the-web#environment-expired) and is rebuilt. To apply a change right away, run the commands in the session or start a new session.

You don't need to enable caching or manage snapshots yourself.

### Setup scripts vs. SessionStart hooks

Use a setup script to provision the VM itself: toolchains and CLI tools that aren't [pre-installed](#installed-tools). Use a [SessionStart hook](/docs/en/hooks#sessionstart) for project setup that should run everywhere, cloud and local, like `npm install`.

Setup scripts and SessionStart hooks run in a fixed order when a cloud session starts. The table compares where you configure them, when they run, and where they run.

| | Setup scripts | SessionStart hooks |
| - | - | - |
| **Where you configure them** | The environment dialog at [claude.ai/code](https://claude.ai/code), plus the **Cloud environments** admin page for [shared environments](#organization-shared-environments) | A [settings file](/docs/en/settings#where-settings-live) such as your repo's `.claude/settings.json`; see [What carries over from your setup](#what-carries-over-from-your-setup) for which files reach a cloud session |
| **When they run** | Before Claude Code launches, skipped when a [cached environment](#environment-caching) exists | After Claude Code launches, on every session including resumed |
| **Where they run** | Cloud sessions only | Local and cloud sessions |

SessionStart hooks in your user-level `~/.claude/settings.json` stay on your machine. These hooks run in each environment:

* **Anthropic-hosted environment**: Claude Code runs hooks from your organization's [server-managed settings](/docs/en/server-managed-settings). Some sessions don't receive those settings, such as [Claude Tag](https://claude.com/docs/claude-tag/overview) sessions. For the repository's hooks, see [What carries over from your setup](#what-carries-over-from-your-setup).
* **[Self-hosted environment](/docs/en/self-hosted-environments-configuration#permissions-and-tool-approval)**: Claude Code also runs the hooks the operator seeded from the runner host's `~/.claude/`, and the hooks in the runner image's managed settings file when that file is one of the [managed sources Claude Code applies](/docs/en/managed-settings#how-claude-code-combines-managed-sources).

### Install dependencies with a SessionStart hook

To install dependencies only in cloud sessions outside a [project](/docs/en/claude-projects#what-threads-pick-up-from-your-repositories)'s threads, pair a SessionStart hook with a script that checks where it's running.

First, add a SessionStart hook to your repo's `.claude/settings.json`. This configuration tells Claude Code to run `scripts/install_pkgs.sh` from your repository whenever a session starts or resumes:

```json theme={null}
{
  "hooks": {
    "SessionStart": [
      {
        "matcher": "startup|resume",
        "hooks": [
          {
            "type": "command",
            "command": "bash \"$CLAUDE_PROJECT_DIR\"/scripts/install_pkgs.sh"
          }
        ]
      }
    ]
  }
}
```

The `matcher` limits the hook to the `startup` and `resume` events, and `$CLAUDE_PROJECT_DIR` resolves to the repository root, so the hook finds the script regardless of the session's working directory.

Next, create the script at `scripts/install_pkgs.sh`. It exits immediately outside the cloud, then installs your dependencies. It skips `npm install` while `package.json`, `package-lock.json`, and the script itself are unchanged since the last successful install:

```bash theme={null}
#!/bin/bash

if [ "$CLAUDE_CODE_REMOTE" != "true" ]; then
  exit 0
fi

cd "$CLAUDE_PROJECT_DIR" || exit 1
hashes=node_modules/.install_pkgs.sha256

if ! sha256sum --check --status "$hashes" 2>/dev/null; then
  # Delete the old hashes first, so a failed install runs again next time
  rm -f "$hashes"
  if npm install; then
    sha256sum scripts/install_pkgs.sh package.json package-lock.json > "$hashes" || rm -f "$hashes"
  fi
fi

# pip skips requirements that are already satisfied
pip install -r requirements.txt
exit 0
```

The `CLAUDE_CODE_REMOTE` check is what scopes the install to cloud sessions: the session VM's environment carries that variable as `true`, it's never `true` locally, so on your laptop the script exits before installing anything.

To confirm `npm install` succeeded, start a cloud session and ask Claude to show `node_modules/.install_pkgs.sha256`. The file lists a hash for each of the three files. If the file is missing, ask Claude to run `npm install` and report the error.

> [!NOTE]
>
> If `npm install` reads other files, such as a workspace's `package.json`, an `.npmrc`, or your `postinstall` script's inputs, add them to the `sha256sum` command that saves the hashes. Otherwise, you keep the old packages after one of those files changes.

#### SessionStart hook limitations in cloud sessions

SessionStart hooks behave the same in the cloud as locally, with these caveats:

* **One repository per session**: in an Anthropic-hosted environment, a session with several repositories doesn't load hooks from any repository's `.claude/settings.json`, so a SessionStart hook you define there doesn't run. Install dependencies for those sessions with a [setup script](#setup-scripts) instead. For a self-hosted environment, see [which repository's settings apply](/docs/en/self-hosted-environments-configuration#repository-settings-in-sessions-with-several-repositories).
* **Not in a project's cloud threads**: a cloud thread in a [project](/docs/en/claude-projects#what-threads-pick-up-from-your-repositories) doesn't run hooks from a repository's `.claude/settings.json`. In an Anthropic-hosted environment, install dependencies for threads with a [setup script](#setup-scripts). In a self-hosted environment, use a hook in the [runner host's settings](/docs/en/self-hosted-environments-configuration#apply-a-hook-or-rule-across-sessions) instead.
* **Requires network access**: install commands need to reach [package registries](#default-allowed-domains). If your environment uses **None** network access, these hooks fail.
* **Proxy compatibility**: some package managers, such as Bun, don't work correctly with the [security proxy](#security-proxy) in Anthropic-hosted environments. Outbound traffic from the session's VM passes through that proxy.
* **Adds startup latency**: hooks run each time a session starts or resumes, unlike setup scripts, which benefit from [environment caching](#environment-caching). Keep install scripts fast by skipping work that's already done, the way the [dependency install script](#install-dependencies-with-a-sessionstart-hook) does.

### Customize the base image

In an Anthropic-hosted environment, use a setup script to install what you need on top of the [provided image](#installed-tools). You can also run your own image as a container alongside Claude with `docker compose`. You can't replace the base image entirely.

## Default allowed domains

If your organization has the unified HIPAA configuration applied, see [Network access with the unified HIPAA configuration](#network-access-with-the-unified-hipaa-configuration) for the domains that sessions can reach.

When the **Allow package managers** checkbox is checked under **Limited** network access, as it is in a new environment, sessions can reach the following domains.

> [accordion] Anthropic services
>
> * api.anthropic.com
> * docs.claude.com
> * platform.claude.com
> * code.claude.com
> * claude.ai
> * claude.com
> * support.claude.com
> * anthropic.com
> * [www.anthropic.com](http://www.anthropic.com)

> [accordion] Version control
>
> * github.com
> * [www.github.com](http://www.github.com)
> * api.github.com
> * npm.pkg.github.com
> * raw.githubusercontent.com
> * pkg-npm.githubusercontent.com
> * objects.githubusercontent.com
> * release-assets.githubusercontent.com
> * codeload.github.com
> * avatars.githubusercontent.com
> * camo.githubusercontent.com
> * gist.github.com
> * gitlab.com
> * [www.gitlab.com](http://www.gitlab.com)
> * registry.gitlab.com
> * bitbucket.org
> * [www.bitbucket.org](http://www.bitbucket.org)
> * api.bitbucket.org

> [accordion] Container registries
>
> * registry-1.docker.io
> * auth.docker.io
> * index.docker.io
> * hub.docker.com
> * [www.docker.com](http://www.docker.com)
> * production.cloudflare.docker.com
> * production.cloudfront.docker.com
> * download.docker.com
> * gcr.io
> * \*.gcr.io
> * ghcr.io
> * mcr.microsoft.com
> * \*.data.mcr.microsoft.com
> * public.ecr.aws

> [accordion] Cloud platforms
>
> * cloud.google.com
> * accounts.google.com
> * gcloud.google.com
> * \*.googleapis.com
> * storage.googleapis.com
> * compute.googleapis.com
> * container.googleapis.com
> * azure.com
> * portal.azure.com
> * microsoft.com
> * [www.microsoft.com](http://www.microsoft.com)
> * \*.microsoftonline.com
> * packages.microsoft.com
> * dotnet.microsoft.com
> * dot.net
> * visualstudio.com
> * dev.azure.com
> * \*.amazonaws.com
> * \*.api.aws
> * oracle.com
> * [www.oracle.com](http://www.oracle.com)
> * java.com
> * [www.java.com](http://www.java.com)
> * java.net
> * [www.java.net](http://www.java.net)
> * download.oracle.com
> * yum.oracle.com
> * \*.r2.cloudflarestorage.com

> [accordion] JavaScript and Node package managers
>
> * registry.npmjs.org
> * [www.npmjs.com](http://www.npmjs.com)
> * [www.npmjs.org](http://www.npmjs.org)
> * npmjs.com
> * npmjs.org
> * yarnpkg.com
> * registry.yarnpkg.com
> * jsr.io
> * npm.jsr.io

> [accordion] Python package managers
>
> * pypi.org
> * [www.pypi.org](http://www.pypi.org)
> * files.pythonhosted.org
> * pythonhosted.org
> * test.pypi.org
> * pypi.python.org
> * pypa.io
> * [www.pypa.io](http://www.pypa.io)

> [accordion] Ruby package managers
>
> * rubygems.org
> * [www.rubygems.org](http://www.rubygems.org)
> * api.rubygems.org
> * index.rubygems.org
> * ruby-lang.org
> * [www.ruby-lang.org](http://www.ruby-lang.org)
> * rubyforge.org
> * [www.rubyforge.org](http://www.rubyforge.org)
> * rubyonrails.org
> * [www.rubyonrails.org](http://www.rubyonrails.org)
> * rvm.io
> * get.rvm.io

> [accordion] Rust package managers
>
> * crates.io
> * [www.crates.io](http://www.crates.io)
> * index.crates.io
> * static.crates.io
> * rustup.rs
> * static.rust-lang.org
> * [www.rust-lang.org](http://www.rust-lang.org)

> [accordion] Go package managers
>
> * proxy.golang.org
> * sum.golang.org
> * index.golang.org
> * golang.org
> * [www.golang.org](http://www.golang.org)
> * goproxy.io
> * pkg.go.dev
>
> If `go get` fails for a module even though these hosts are allowed, see [Fix a Go module that fails to download](#fix-a-go-module-that-fails-to-download).

> [accordion] JVM package managers
>
> * maven.org
> * repo.maven.org
> * central.maven.org
> * repo1.maven.org
> * repo.maven.apache.org
> * maven.google.com
> * jcenter.bintray.com
> * gradle.org
> * [www.gradle.org](http://www.gradle.org)
> * services.gradle.org
> * plugins.gradle.org
> * plugins-artifacts.gradle.org
> * kotlinlang.org
> * [www.kotlinlang.org](http://www.kotlinlang.org)
> * spring.io
> * repo.spring.io

> [accordion] Other package managers
>
> * packagist.org (PHP Composer)
> * [www.packagist.org](http://www.packagist.org)
> * repo.packagist.org
> * nuget.org (.NET NuGet)
> * [www.nuget.org](http://www.nuget.org)
> * api.nuget.org
> * pub.dev (Dart/Flutter)
> * api.pub.dev
> * hex.pm (Elixir/Erlang)
> * [www.hex.pm](http://www.hex.pm)
> * cpan.org (Perl CPAN)
> * [www.cpan.org](http://www.cpan.org)
> * metacpan.org
> * [www.metacpan.org](http://www.metacpan.org)
> * api.metacpan.org
> * cocoapods.org (iOS/macOS)
> * [www.cocoapods.org](http://www.cocoapods.org)
> * cdn.cocoapods.org
> * haskell.org
> * [www.haskell.org](http://www.haskell.org)
> * hackage.haskell.org
> * swift.org
> * [www.swift.org](http://www.swift.org)

> [accordion] Linux distributions
>
> * archive.ubuntu.com
> * security.ubuntu.com
> * ubuntu.com
> * [www.ubuntu.com](http://www.ubuntu.com)
> * \*.ubuntu.com
> * ppa.launchpad.net
> * launchpad.net
> * [www.launchpad.net](http://www.launchpad.net)
> * \*.nixos.org

> [accordion] Development tools and platforms
>
> * dl.k8s.io (Kubernetes)
> * pkgs.k8s.io
> * k8s.io
> * [www.k8s.io](http://www.k8s.io)
> * releases.hashicorp.com (HashiCorp)
> * apt.releases.hashicorp.com
> * rpm.releases.hashicorp.com
> * archive.releases.hashicorp.com
> * hashicorp.com
> * [www.hashicorp.com](http://www.hashicorp.com)
> * repo.anaconda.com (Anaconda/Conda)
> * conda.anaconda.org
> * anaconda.org
> * [www.anaconda.com](http://www.anaconda.com)
> * anaconda.com
> * continuum.io
> * apache.org (Apache)
> * [www.apache.org](http://www.apache.org)
> * archive.apache.org
> * downloads.apache.org
> * eclipse.org (Eclipse)
> * [www.eclipse.org](http://www.eclipse.org)
> * download.eclipse.org
> * nodejs.org (Node.js)
> * [www.nodejs.org](http://www.nodejs.org)
> * developer.apple.com
> * developer.android.com
> * pkg.stainless.com
> * binaries.prisma.sh

> [accordion] Cloud services and monitoring
>
> * http-intake.logs.datadoghq.com
> * \*.datadoghq.com
> * \*.datadoghq.eu
> * api.honeycomb.io

> [accordion] Content delivery and mirrors
>
> * sourceforge.net
> * \*.sourceforge.net
> * packagecloud.io
> * \*.packagecloud.io
> * fonts.googleapis.com
> * fonts.gstatic.com

> [accordion] Schema and configuration
>
> * json-schema.org
> * [www.json-schema.org](http://www.json-schema.org)
> * json.schemastore.org
> * [www.schemastore.org](http://www.schemastore.org)

> [accordion] Model Context Protocol
>
> * \*.modelcontextprotocol.io

## Related resources

* [Cloud sessions reference](/docs/en/claude-code-on-the-web): start, manage, and share cloud sessions
* [Cloud sessions quickstart](/docs/en/web-quickstart): connect GitHub and start your first cloud session
* [Claude Tag](https://claude.com/docs/claude-tag/overview): sessions Claude starts from Slack run in the same environments
* [Cloud scheduled tasks](/docs/en/routines): scheduled runs use the same environments and network access levels
* [Remote Control](/docs/en/remote-control): run sessions on your own machine's network and files instead
* [Self-hosted environments](/docs/en/self-hosted-environments): run cloud sessions on your organization's own infrastructure
* [SessionStart hooks](/docs/en/hooks#sessionstart): repo-committed setup that runs in local and cloud sessions
* [Server-managed settings](/docs/en/server-managed-settings): organization policy delivered from the admin console