# Run Claude Code behind a corporate launcher
Source: https://code.claude.com/docs/en/corporate-launcher

Route the processes Claude Code starts from its own binary, including the background service and every agent view session, through a required launcher with CLAUDE_CODE_PROCESS_WRAPPER or the processWrapper setting.

Some organizations require every process on a workstation to start through a mandatory launcher. The launcher applies the sandbox, network controls, or credential injection that the company's security posture depends on, and a binary that starts without it is a policy violation.

`CLAUDE_CODE_PROCESS_WRAPPER` starts every process Claude Code launches from its own binary through your launcher: the [background service](/docs/en/agent-view#the-supervisor-process), every session it hosts in [agent view](/docs/en/agent-view), and Claude Code's relaunches after an update. Set it to your launcher's absolute path, and Claude Code runs the launcher with the Claude Code command as its arguments.

A launcher that wraps the `claude` command on your `PATH` can't reach the background service or the sessions it hosts, because they start from the binary's direct path without looking up `claude`.

> [!NOTE]
>
> `CLAUDE_CODE_PROCESS_WRAPPER` requires Claude Code v2.1.208 or later. Earlier versions ignore the variable and start every process unwrapped. The equivalent [`processWrapper` setting](/docs/en/settings-reference#processwrapper) requires v2.1.210 or later. Earlier versions ignore it as an unknown key, apply no launcher, and report no error.
>
> After deploying either form, use the [Verify step](#set-up-the-launcher) to confirm the running version applies it.

## What the launcher covers

With `CLAUDE_CODE_PROCESS_WRAPPER` set, Claude Code starts each of the following processes through your launcher:

* The background service that `claude agents` and background sessions start on demand.
* The terminal host and the Claude Code session inside every agent view row, including the warm standby sessions the service keeps ready.
* Sessions the service respawns after an update or a crash.
* The relaunch Claude Code performs of itself to finish installing an update, including agent view's restart-for-update action.
* The session processes that [Remote Control](/docs/en/remote-control) starts. Requires Claude Code v2.1.210 or later.
* The split-pane teammate sessions that [agent teams](/docs/en/agent-teams) start in tmux or iTerm2. Teammate panes are interactive rather than background processes, but Claude Code starts them from its own binary, so the launcher covers them. Requires Claude Code v2.1.210 or later.

On Windows, the variable is ignored: the launcher contract depends on `exec`, which Windows doesn't support. A Windows machine with the variable set runs every process unwrapped and keeps working, and the only signal is a warning in the [debug log](/docs/en/troubleshooting). If your launcher policy covers Windows, the variable doesn't satisfy it there: count Windows machines as unwrapped when you plan the rollout.

### Processes that start outside the launcher

The following processes don't start through the launcher:

* A session you start yourself in a terminal, which runs however you invoked it. To cover these sessions, put a script named `claude` in a directory earlier on `PATH` that runs your launcher with the real binary; don't replace the managed symlink. The background service and its sessions start without a `PATH` lookup, so the two launchers don't stack there.
* A session opened from a `claude-cli://` deep link, which starts in a new terminal without your launcher. To prevent deep links from opening sessions for a new user, set [`disableDeepLinkRegistration`](/docs/en/settings-reference#disabledeeplinkregistration) to `"disable"` before that user first runs Claude Code. For a user who already has a [registered handler](/docs/en/deep-links#registration-and-supported-platforms), deep links keep opening sessions, because the setting doesn't remove the handler.
* The relaunch that `--worktree` combined with `--tmux` performs: the terminal multiplexer starts that pane, not Claude Code's binary.
* The native-messaging host that [Claude in Chrome](/docs/en/chrome) registers: the browser starts it, not Claude Code's binary.

The VS Code extension's chat panel also starts outside the launcher. To include it, set [`claudeProcessWrapper`](/docs/en/vs-code-settings#startup-settings) in VS Code's user or remote settings to the launcher's path, or to a script that adds the launcher's arguments. The setting also [changes other behavior](/docs/en/vs-code-settings#run-your-own-claude-code-binary), such as the starting permission mode.

### Helper process names in process monitors

With a launcher configured, `ps` and Activity Monitor no longer show Claude Code's `claude bg-pty-host` and `claude bg-spare` labels for the background helper processes, because the launcher's `exec` rebuilds the argument list. Losing the labels is a side effect, not concealment: the processes are otherwise unchanged, and Claude Code identifies its own processes by binary path, never by display name.

## Set up the launcher

**1. Write the launcher script**

Create an executable script at an absolute path, such as `/opt/corp/launcher`. Claude Code runs it with the full Claude Code command as its arguments, and the script must end by calling `exec "$@"` so it replaces itself with Claude Code:

```bash theme={null}
#!/bin/sh
# Your organization's setup: enter the sandbox, apply
# network controls, or inject credentials.
exec "$@"
```

Make it executable with `chmod +x`. The setup portion is whatever your launcher must do before Claude Code runs; [the launcher contract](#the-launcher-contract) below lists the rules the script has to follow.

> [!NOTE]
>
> If you previously replaced the `~/.local/bin/claude` symlink with your launcher, restore the original symlink in the same change. A replaced symlink makes the first wrapped session start the background service through both launchers at once, and it puts the installation into an externally managed state: `/doctor` reports it, auto-update leaves the file in place, and cleanup of old versions stays disabled until the installer manages that path again.

**2. Set CLAUDE_CODE_PROCESS_WRAPPER in settings**

Set the variable in the `env` block of a settings file so the detached background service inherits it. A shell `export` isn't enough: the background service starts on demand, outlives your shell, and never re-reads shell profiles.

For one machine, add it to `~/.claude/settings.json`. To deploy it to every machine in your organization, put the same block in [managed settings](/docs/en/managed-settings):

```json theme={null}
{
  "env": {
    "CLAUDE_CODE_PROCESS_WRAPPER": "/opt/corp/launcher"
  }
}
```

When more than one source sets the variable, the managed settings value overrides both `~/.claude/settings.json` and a value exported in the shell, so users can't point self-spawns at a different launcher.

The [`processWrapper` setting](/docs/en/settings-reference#processwrapper) carries the same value as a named, top-level settings key. Set it when your organization pushes settings as individual keys rather than an `env` block. The `processWrapper` setting requires Claude Code v2.1.210 or later. The following settings file sets the same launcher through the key:

```json theme={null}
{
  "processWrapper": "/opt/corp/launcher"
}
```

`CLAUDE_CODE_PROCESS_WRAPPER` takes precedence when both are set.

Because `processWrapper` is a named setting, an organization that delivers it through [remote managed settings](/docs/en/managed-settings#delivery-mechanisms) sees it listed on the [security approval dialog](/docs/en/server-managed-settings#security-approval-dialogs) alongside the other settings that run administrator-supplied executables.

Project and local settings can't configure the launcher. A file committed to a repository must not be able to put a binary in front of every Claude Code process on the machine, so Claude Code ignores `CLAUDE_CODE_PROCESS_WRAPPER` in `.claude/settings.json` or `.claude/settings.local.json` with a warning in the [debug log](/docs/en/troubleshooting), and never reads the `processWrapper` key from those files.

**3. Restart the background service and your sessions**

A running background service and any open `claude` sessions read the variable once at startup, so they keep launching unwrapped processes until restarted. Run `claude daemon stop --any` to stop the on-demand service. The next command that needs it, such as `claude agents`, starts a wrapped one. Then restart your open `claude` sessions.

On machines you can't restart yourself, the first session started after the settings push retires a leftover unwrapped on-demand service automatically. A machine where no new session starts keeps its unwrapped background service until one does.

**4. Verify**

Run `/status` in a session: the Self-exec entry shows the resolved launch command and warns when the running background service doesn't match it. `claude daemon status` prints the same information from the shell, including after you unset the variable, when `/status` no longer shows the entry.

## The launcher contract

When the launcher can't run, Claude Code refuses to start the process instead of starting it unwrapped. On Windows, [the variable is ignored](#what-the-launcher-covers) and processes start unwrapped. Claude Code holds the script to these rules:

* **End with `exec "$@"`.** A launcher that forks a child and exits leaves an orphaned Claude Code process the background service can't track. Agent view marks such a session failed with a message naming the launcher, and the service reaps what the launcher left behind.
* **Don't reorder, absorb, or add to Claude Code's arguments.** Remove the launcher's [own arguments](#pass-arguments-to-the-launcher), which come first, and pass the rest to `exec` as it arrived.
* **Pass every inherited environment variable through to `exec`.** Adding variables, such as injected credentials, is fine; dropping inherited ones is not.
  * The per-session authentication tokens, the model and provider selection, and `CLAUDE_CODE_PROCESS_WRAPPER` itself all travel on the inherited environment, so a launcher that rebuilds it from an allow list breaks the sessions it starts, and `/status` reports a launcher mismatch.
  * If the launcher must enter a namespace or sandbox that resets the environment, re-export the inherited environment inside it verbatim.
* **Reach `exec` within about three seconds each time the launcher runs.** A background session can run the launcher three times in series before its first output. Do slow work such as a single sign-on exchange lazily or from a cache, and give any step that waits on the network its own time limit.
* **Tolerate being invoked from inside itself.** Claude Code applies the launcher to every nested self-spawn, so a launcher that acquires an exclusive resource must detect that it already holds it.
* **Don't write to the terminal or standard output before Claude Code starts.** Anything printed before the `exec` is reported as the crash cause if the session dies before initializing. Text on standard output also reaches a program that reads Claude Code's output, such as a script that parses `claude -p` results.
* **Don't depend on how arguments are spelled.** A flag's value can arrive as its own argument, `--flag value`, or joined to the flag, `--flag=value`. Which form a flag uses can change between versions.
* **Run `exec` from the directory the launcher started in.** Claude Code works in the directory it starts in, so a launcher that changes directory can start a session in the wrong project. If the launcher must enter a namespace or sandbox that resets the working directory, change back to the starting directory inside it, before the `exec`.
* **Don't read standard input.** A command that reads it before the `exec`, such as one that asks for a password, can wait for input that doesn't come and leave the session stuck. It can also take input meant for Claude Code, and the session can then run without that input and report no error. Redirect such a command's input from `/dev/null`.
* **Call other programs by absolute path.** The launcher can start with a `PATH` that lacks the directories your shell profile adds.

### Format of the launcher value

`CLAUDE_CODE_PROCESS_WRAPPER` and the `processWrapper` setting take the same format. For most launchers, the value is the script's absolute path, like `/opt/corp/launcher`.

To pass your launcher arguments of its own, write them after the path. Claude Code parses the value as an argument list, not a shell command:

* Whitespace separates tokens, and double quotes group a token that contains spaces. A single quote is an ordinary character, so `'a b'` is two tokens.
* A value that starts with `[` is read as a JSON string array, such as `["/opt/corp/launcher", "--profile", "cc"]`.
* Shell syntax doesn't work: there is no variable expansion or globbing, and an unquoted operator such as `;`, `|`, `&`, or `$(` is rejected as a configuration error rather than reinterpreted.

When the value can't be used, Claude Code refuses to start the affected process and [reports the reason](/docs/en/errors#claude_code_process_wrapper-launcher-errors).

In a settings file, write the array form inside a JSON string and escape its quotes: `"[\"/opt/corp/launcher\", \"--profile\", \"cc\"]"`.

### Pass arguments to the launcher

Write the launcher's own arguments after its path in [the value](#format-of-the-launcher-value), and remove them in the script before the `exec` call. They reach the script first, ahead of the Claude Code command. The following script, written for the value `/opt/corp/launcher --profile cc`, saves the profile name and then removes both arguments with `shift`:

```bash theme={null}
#!/bin/sh
if [ "$1" = "--profile" ]; then
  profile="$2"
  shift 2
fi
# Your organization's setup for "$profile".
exec "$@"
```

Use the [Verify step](#set-up-the-launcher) to see the launch command Claude Code resolved from the value.

## Relationship to `CLAUDE_CODE_SHELL_PREFIX`

`CLAUDE_CODE_PROCESS_WRAPPER` wraps Claude Code's own processes and passes the command through as separate argv tokens for the launcher to `exec`. [`CLAUDE_CODE_SHELL_PREFIX`](/docs/en/env-vars) wraps the shell commands Claude runs on your behalf, such as Bash tool calls, hooks, and the commands that start stdio MCP servers, and passes each one as a single shell-quoted string in `$1` for the wrapper to re-evaluate. A launcher written for one doesn't work as the other.

## Related resources

* [Agent view](/docs/en/agent-view): the background sessions and supervisor process the launcher covers
* [Environment variables](/docs/en/env-vars): the `CLAUDE_CODE_PROCESS_WRAPPER` reference entry
* [Managed settings](/docs/en/permissions#managed-settings): deliver the `env` block across a fleet
* [Launcher error reference](/docs/en/errors#claude_code_process_wrapper-launcher-errors): the refusal messages and how to recover