# Manage costs effectively
Source: https://code.claude.com/docs/en/costs

Track token usage, set team spend limits, and reduce Claude Code costs with context management, model selection, extended thinking settings, and preprocessing hooks.

Claude Code charges by API token consumption. For subscription plan pricing (Pro, Max, Ultra, Team, Enterprise), see [claude.com/pricing](https://claude.com/pricing). Per-developer costs vary widely based on model selection, codebase size, and usage patterns such as running multiple instances or automation.

Across enterprise deployments, the average cost is around \$13 per developer per active day and \$150-250 per developer per month, with costs remaining below \$30 per active day for 90% of users. To estimate spend for your own team, start with a small pilot group and use the tracking tools below to establish a baseline before wider rollout.

This page covers Claude Code usage only: how to [track your costs](#track-your-costs), [manage costs for your organization](#manage-costs-for-your-organization), and [reduce token usage](#reduce-token-usage). For usage limits in other Claude products, see the [Claude Help Center](https://support.claude.com).

## Track your costs

### Using the `/usage` command

> [!NOTE]
>
> The Session block in `/usage` shows API token usage and is intended for API users. On Pro, Max, and Ultra, the `Estimated cost` figure isn't your bill. For how usage credits are billed, see [Manage usage credits for paid Claude plans](https://support.claude.com/en/articles/12429409-manage-usage-credits-for-paid-claude-plans). Subscribers see plan usage bars, activity stats, and a usage breakdown on the same screen.

Run `/usage` at the Claude Code prompt and look under the **Session** heading for your current session's token usage.

Claude Code computes the dollar figure locally from token counts at list price, unless a [`modelPricing`](/docs/en/settings-reference#modelpricing) table is in effect. An administrator sets one in your organization's managed settings so the figure uses your contracted rates, and while a table is in effect the `Estimated cost` line carries the note `at your organization's configured rates`. The figure is an estimate, so for authoritative billing see [Manage costs for your organization](#manage-costs-for-your-organization).

```text theme={null}
Estimated cost:        $0.55
Total duration (API):  6m 20s
Total duration (wall): 6h 33m 10s
Total code changes:    0 lines added, 0 lines removed
Usage by model:
   claude-sonnet-4-6:  1.2k input, 5.3k output, 940.0k cache read, 50.0k cache write ($0.55)
```

These totals reset when `/clear` starts a new session, so the next session's total cost starts at \$0. Before v2.1.211, they kept accumulating across `/clear` for the lifetime of the Claude Code process.

For a response from the Claude API billed at the 1.1× [data residency rate](https://platform.claude.com/docs/en/about-claude/pricing#data-residency-pricing), Claude Code multiplies the list price of that response's tokens by 1.1 in the session cost figure. The same total appears in the [status line's cost field](/docs/en/statusline#cost-and-duration-tracking), and the multiplied figure also counts toward [`--max-budget-usd`](/docs/en/cli-reference#cli-flags).

#### Prompt cache statistics

After the main conversation's first API response, Claude Code also adds a `Prompt cache (main)` line to the Session block, summarizing the session's [prompt cache](/docs/en/prompt-caching) use: the request count, the share of input tokens served from cache, cache misses, and whether the cache is warm right now. Requires Claude Code v2.1.251 or later.

```text theme={null}
Prompt cache (main):   14 requests · 91% of input tokens from cache · 2 misses (last 6m 10s ago, 310.2k tokens re-cached) · 1 expected rebuild (compaction or tool-result clearing) · warm (1h TTL, last activity 40s ago)
```

The misses, expected rebuilds, and warm or cold parts of the line mean the following:

* **Misses**: requests that re-processed content the cache already held, with the time of the last miss and how many tokens those requests wrote back to the cache. [Actions that invalidate the cache](/docs/en/prompt-caching#actions-that-invalidate-the-cache) lists the usual causes. When Claude Code can identify a likely cause for the last miss, the line names it too, for example `likely cause: tool definitions changed`. The likely-cause text requires Claude Code v2.1.260 or later.
* **Expected rebuilds**: when Claude Code has itself just rewritten the conversation, by [compaction](/docs/en/prompt-caching#compacting-the-conversation) or by clearing old tool results from context, it counts the same kind of miss as an expected rebuild instead. This part appears only after at least one expected rebuild has happened.
* **Warm or cold**: whether the cached prefix is still within its [cache lifetime](/docs/en/prompt-caching#cache-lifetime), with the TTL in effect. When the cache is cold, the line shows how long the session has been idle. When no response has reported cache tokens, the line ends with `no prompt caching reported by the API` instead.

The counts come from the cache token fields in the API's responses, so the line works on every provider and gateway. It covers the main conversation only, not subagents. `/clear` resets it with the rest of the Session block.

Status line scripts can read the same numbers from the [`prompt_cache` object](/docs/en/statusline#prompt-cache-fields).

#### Plan usage breakdown

On a Pro, Max, Ultra, Team, or Enterprise plan, `/usage` also shows a breakdown of what counts against your plan limits, with recommendations:

* **Attribution**: recent usage attributed to skills, subagents, plugins, and individual MCP servers, each shown as a percentage of the total. An MCP server's share counts only the requests that consumed one of its tool results. Before v2.1.222, after one call to an MCP server, Claude Code attributed every subsequent request to that server, overstating its share.
* **Recommendations**: suggested changes, one per row. Each row starts with a share of your recent usage, at least 10%, as in `25%  Trim ~/code/api/CLAUDE.md · 49k tokens per request`.
  * **How to read the share**: it tells you how much of your usage the row applies to, not how much the change saves. One request can count toward several rows, so the shares can add up to more than 100%.
  * **How to apply recommendations**: to have Claude Code apply the ones it can, see [Apply recommendations with the fix shortcut](#apply-recommendations-with-the-fix-shortcut)
* **Loops**: a row for each of the heaviest [`/loop` or other session-scoped scheduled tasks](/docs/en/scheduled-tasks) that ran recently in terminal sessions, ordered by total tokens, with a count of the rest. Requires Claude Code v2.1.242 or later.
  * **What each row reports**: how often the task fires, how many times it ran, its total and per-run tokens, and when it last ran
  * **Stopped and re-created loops**: Claude Code keys a row by the task's prompt, so a loop you stop and re-create stays one row

Press `d` or `w` to switch between the last 24 hours and the last 7 days. The figures are approximate and computed from local session history on this machine, so usage from other devices or claude.ai is not included.

In the [VS Code extension](/docs/en/vs-code#check-account-and-usage), the attribution shares and recommendations appear in the Account & usage dialog with a Day and Week toggle, without the Loops rows.

#### Apply recommendations with the fix shortcut

When the `/usage` footer shows a hint such as `f to fix 2 of 3`, press `f` to have Claude Code act on the recommendations it can. The `f` shortcut requires Claude Code v2.1.305 or later.

1. After any turn in progress ends, Claude Code runs each [`/effort`](/docs/en/model-config#adjust-effort-level) command shown in a row without `run`.
2. Claude then gets one prompt with a step for each of the other rows it can act on. The prompt asks Claude to show you each change before making it.

To see what pressing `f` does with each of your rows, find the row's shape in the first column:

| Row shape | Example row | When you press `f` |
| :- | :- | :- |
| Ends in an `/effort` command with no `run` before it | `40%  Switch from max to high effort · /effort high` | Claude Code runs the command |
| Ends in `run` and a command | `30%  Compact before you step away · run /compact` | Nothing happens for this row. Run the command yourself at the Claude Code prompt |
| Ends in anything else | `25%  Trim ~/code/api/CLAUDE.md · 49k tokens per request` | Claude gets a step in the prompt for some of these rows, and nothing happens for the rest. If Claude shows you no change for a row, follow that recommendation yourself |

In `f to fix 2 of 3`, the first number counts the rows Claude Code acts on when you press `f`, and the second counts the rows shown. A hint with no `of` in it, such as `f to fix both`, means Claude Code acts on every row shown.

While [Remote Control](/docs/en/remote-control) is connected, the footer shows no `f` hint. If pressing `f` closes `/usage` with `Nothing was sent. Turn off Remote Control to use fixes.`, Remote Control connected while `/usage` was open. To use `f` again, [disconnect Remote Control](/docs/en/remote-control#check-connection-status), then run `/usage` at the Claude Code prompt and press `f` again.

#### Check your usage-credits spend

`/usage` also shows a usage-credits row while [usage credits](#add-usage-credits-to-your-subscription) are on. What the row shows depends on your plan:

* **Pro, Max, and Ultra**: your spend for the current month, measured against your monthly spend limit when you have set one. When you haven't set a limit, the row shows `Unlimited` and no spend figure.
* **Team and Enterprise**: your own spend for the current month, measured against any [limit your organization set](#claude-for-teams-and-enterprise) that applies to you. A limit that covers the whole organization doesn't appear in the row. When you have no limit of your own, the row shows your spend with no limit beside it. While usage credits are off for you, `/usage` shows no usage-credits row.

When you have a spend limit, the row appears as soon as usage credits are on and shows 0% until you first spend usage credits. Before v2.1.236, `/usage` showed the row only on Pro, Max, and Ultra plans, and a row with a spend limit stayed hidden until you had spent something.

#### When the usage request fails

When the request for your plan limits fails, most often because the usage endpoint is rate limited, `/usage` shows a note about the failure and any usage bars it already has. If you see the `Showing last-known usage` note, the bars were saved on this machine within the past 60 minutes. Press `r` to retry.

A message such as `rate limited until 3:14am` in `/usage` means Claude Code can't fetch your plan limits again until then, not that your work with Claude is limited. If you press `r` earlier, expect the same message. Press `r` after that time for fresh data.

### Read the token count beside the spinner

While Claude works in the main conversation, the line beside the spinner can end with an elapsed time and a token count, as in `Deciphering… (10m 27s · ↓ 5.5k tokens)`. It is a live, approximate count of the output the current turn has produced so far. The arrow beside the count points down while output arrives or tools run.

* **What it covers**: output the turn generates, such as the text and tool calls Claude streams back, its thinking, and the output of subagents that run in the [foreground](/docs/en/sub-agents#run-subagents-in-foreground-or-background)
* **What it leaves out**: what Claude Code sends to the model, so your prompt, the conversation history, and the rest of your context don't move it
* **When it resets**: at the start of each turn, and when Claude Code [compacts the conversation](/docs/en/prompt-caching#compacting-the-conversation)
* **When it stays hidden**: until output starts arriving, when the row is too narrow to fit it, and in [screen reader mode](/docs/en/accessibility)

It won't match the `Usage by model` output figures in the `/usage` Session block, which add up the whole session rather than one turn. It also differs from the token count [verbose mode adds](/docs/en/statusline#notifications-share-the-status-line-row), because that count measures the size of your context rather than one turn's output.

### Analyze your usage patterns

Run [`/insights`](/docs/en/commands#all-commands) for a report on how you work rather than how many tokens you've used. It analyzes your recent sessions on this machine and writes an HTML report covering what you work on, friction points such as misunderstood requests or buggy code, and suggestions for using Claude Code more effectively. A single run analyzes up to 200 sessions it hasn't seen before and skips very short ones. When sessions are left out, the report header shows the analyzed count with the total in parentheses, for example `200 sessions (412 total)`.

When [auto mode](/docs/en/permission-modes#eliminate-prompts-with-auto-mode) is available to the session and your recent sessions mostly ran without it, the report can also include an estimate of how many permission prompts auto mode could have handled across those sessions.

Claude Code writes the latest report to `~/.claude/usage-data/report.html` and saves a timestamped copy of each run in the same directory, so earlier reports aren't overwritten. Claude Code deletes reports on the same schedule as the rest of your session data: at startup, it removes files older than [`cleanupPeriodDays`](/docs/en/claude-directory#cleaned-up-automatically), 30 days by default.

You can run `/insights` on any plan and with any provider. The analysis runs through the same provider and account as your regular sessions, and the tokens count against your plan or API usage. Sessions from other devices and claude.ai aren't included.

### Add usage credits to your subscription

[Usage credits](https://support.claude.com/en/articles/12429409-extra-usage-for-paid-claude-plans) let you keep working past your plan's usage limit. To manage them, run `/usage-credits` after signing in with your claude.ai subscription through `/login`. The command isn't available with API key authentication, and it can be missing if your organization can't turn on usage credits.

In self-serve Enterprise organizations, Enterprise trials, and Enterprise organizations billed through AWS Marketplace, the command requires Claude Code v2.1.248 or later; earlier versions reject it with [`Unknown command: /usage-credits`](/docs/en/errors#unknown-command).

This table shows what the command does for each role:

| Your role | What `/usage-credits` does |
| :- | :- |
| Pro, Max, or Ultra subscriber | Opens [**Settings > Usage**](https://claude.ai/settings/usage) on claude.ai in the browser. In its **Usage credits** section you can turn usage credits on or off and check your credit balance, this month's spend, and your monthly spend limit |
| Team or Enterprise member with billing access | Opens your organization's usage settings, [**Organization settings > Usage**](https://claude.ai/admin-settings/usage), in the browser |
| Team or Enterprise member without billing access | When you type it in a [foreground](/docs/en/agent-view) terminal session, Claude Code can ask you to confirm, then send a request to your organization's admins. Before v2.1.211, Claude Code sent the request without a confirmation step |

If you run `/usage-credits` again while your earlier request is waiting on an admin, Claude Code tells you a request has already been sent rather than sending a duplicate. After an admin dismisses your request, running the command again sends a new one. Before v2.1.222, a dismissed request also blocked new requests.

On Pro, Max, and Ultra plans, when you reach your spend limit with usage credits left, run `/rate-limit-options` in the terminal to raise or remove the limit. If the server rejects the change, see [Could not update your spend limit](/docs/en/errors#could-not-update-your-spend-limit).

## Manage costs for your organization

Which controls you have depends on how your organization accesses Claude Code: a Claude for Teams or Enterprise plan, the Claude Console, or a cloud provider. On the Console and on cloud providers, usage is billed per token to your organization. If your organization mixes sign-in methods, each developer is metered according to the one they authenticated with.

The table maps each setup to where you see spend, where you cap it, and how you pull per-user numbers. On an individual Pro, Max, or Ultra plan you have no organization to manage, so track your own usage-credit spend, including [fast mode](/docs/en/fast-mode#see-where-fast-mode-spend-appears), under [Add usage credits to your subscription](#add-usage-credits-to-your-subscription).

| Your setup | See spend | Cap spend | Per-user reporting |
| :- | :- | :- | :- |
| [Claude for Teams or Enterprise](#claude-for-teams-and-enterprise) | [Spend report in org analytics](https://support.claude.com/en/articles/12883420-view-usage-analytics-for-team-and-enterprise-plans) | Spend limits in admin settings | [Spend report CSV](https://support.claude.com/en/articles/12883420-view-usage-analytics-for-team-and-enterprise-plans); [Enterprise Analytics API](https://platform.claude.com/docs/en/api/admin/analytics) on Enterprise |
| [Claude Console (API)](#claude-console) | [Console Cost page](https://platform.claude.com/cost) | Organization and workspace spend limits | [Console dashboard](https://platform.claude.com/claude-code), [Claude Code Analytics API](https://platform.claude.com/docs/en/build-with-claude/claude-code-analytics-api) |
| [Amazon Bedrock, Google Cloud's Agent Platform, or Microsoft Foundry](#cloud-providers) | Your cloud billing console | Your cloud's budget controls | [OpenTelemetry](/docs/en/monitoring-usage) or an [LLM gateway](/docs/en/llm-gateway) |

[OpenTelemetry export](/docs/en/monitoring-usage) works on every setup and is the only option that streams per-user token and cost metrics into your own observability stack in near real time.

### Report spend at your contracted rates

By default, Claude Code computes every cost figure it shows developers at list price, so if your organization pays contracted rates, the figures in `/usage`, the status line, and OpenTelemetry don't match your bill. To make them match, set the [`modelPricing`](/docs/en/settings-reference#modelpricing) managed setting to your rates. The setting changes what Claude Code reports, not what Anthropic charges. Requires Claude Code v2.1.242 or later.

**1. Write the setting**

Enter the terms from your contract in one or both of these fields. The [`modelPricing` entry](/docs/en/settings-reference#modelpricing) has an example.

* **`overrides`**: each model's per-million-token rates
* **`multiplier`**: below 1 for a flat discount or above 1 for a markup. A markup requires Claude Code v2.1.271 or later.

**2. Deploy it through managed settings**

Deliver it as [managed settings](/docs/en/managed-settings): server-managed settings, an MDM policy, `managed-settings.json`, or a [policy helper](/docs/en/managed-settings#compute-the-policy-with-a-helper-program).

**3. Confirm the setting loaded**

Run `/usage` in a session that has [received the managed settings](/docs/en/managed-settings#read-the-source-in-%2Fstatus). The Session block's `Estimated cost` line shows `at your organization's configured rates`.

Update the setting when your contract changes.

The figures are estimates. The per-million-token prices in the `/model` picker stay at list price.

### Claude for Teams and Enterprise

On Claude for Teams and Enterprise plans, you use claude.ai to manage Claude Code spend. For usage limits and billing on each plan, see [Use Claude Code with your Team or Enterprise plan](https://support.claude.com/en/articles/11845131-use-claude-code-with-your-team-or-enterprise-plan).

* **See spend**: the [spend report in org analytics](https://support.claude.com/en/articles/12883420-view-usage-analytics-for-team-and-enterprise-plans) shows estimated spend per user and per model, with CSV export, updated daily. On Team plans and on seat-based Enterprise plans, which have Standard and Premium seats, the report covers usage-credit spend and appears once an Owner turns on [usage credits](https://support.claude.com/en/articles/12005970-manage-usage-credits-for-team-and-seat-based-enterprise-plans). To see spend by cost code on eligible Enterprise plans, see [Track spend by cost code with project tags](https://support.claude.com/en/articles/18251257-track-spend-by-cost-code-with-project-tags).
* **See adoption**: the [analytics dashboard](https://claude.ai/analytics/claude-code) shows daily active users, sessions, and contribution metrics, with CSV export of contribution data. See [track team usage with analytics](/docs/en/analytics).
* **Cap spend**: set spend limits at [**Organization settings > Usage**](https://claude.ai/admin-settings/usage). For how spend limits work, see the Help Center article for [Team and seat-based Enterprise plans](https://support.claude.com/en/articles/12005970-manage-usage-credits-for-team-and-seat-based-enterprise-plans) or for [usage-based Enterprise plans](https://support.claude.com/en/articles/11526368-how-am-i-billed-for-my-enterprise-plan).
* **Pull per-user numbers**: on the Enterprise plan, the [Enterprise Analytics API](https://platform.claude.com/docs/en/api/admin/analytics) returns per-user usage and cost reports across Claude surfaces, including Claude Code. A Primary Owner [turns it on and creates a key](/docs/en/analytics#access-data-programmatically). On the Teams plan, export the [spend report CSV](https://support.claude.com/en/articles/12883420-view-usage-analytics-for-team-and-enterprise-plans), which lists token usage and estimated spend per user and per model.

For how consumption differs across Claude chat, Claude Code, and Cowork, see the [Claude Enterprise consumption guide](https://support.claude.com/en/articles/14782391-claude-enterprise-consumption-guide).

### Claude Console

API organizations manage Claude Code spend with the organization's [spend limit](https://platform.claude.com/docs/en/api/rate-limits#setting-your-own-spend-limit) and with [workspaces](https://platform.claude.com/docs/en/build-with-claude/workspaces). You can [set workspace spend limits](https://platform.claude.com/docs/en/build-with-claude/workspaces#workspace-limits) and [view cost and usage reporting](https://platform.claude.com/docs/en/build-with-claude/workspaces#usage-and-cost-tracking) in the Console.

> [!NOTE]
>
> The first time a member signs in and Claude Code [creates an API key](/docs/en/authentication#sign-in-without-an-api-key) for them, a workspace called "Claude Code" is automatically created in your Console organization. You can't create API keys for this workspace yourself; it is exclusively for Claude Code authentication and usage.
>
> For most organizations, Claude Code traffic in this workspace counts toward your organization's overall API rate limits. To cap the workspace's share, you can set a [rate limit for this workspace](https://platform.claude.com/docs/en/api/rate-limits#setting-lower-limits-for-workspaces) on the Console's [Rate limits page](https://platform.claude.com/usage/limits).

On the Console's [Cost](https://platform.claude.com/spending/cost) and [Usage](https://platform.claude.com/spending/api-usage) pages, the **No API key** entry includes Claude Code usage from developers who [signed in without an API key](/docs/en/authentication#sign-in-without-an-api-key).

To see each person's usage, set **Group by** to **User** on the Cost or Usage page. Usage that isn't tied to a person, such as a service account's, shows as **No user**. To group by user, you need a role that can see every member and workspace, such as [Admin](https://platform.claude.com/docs/en/manage-claude/admin-api#organization-roles-and-permissions).

For per-user reporting, the [Console dashboard](https://platform.claude.com/claude-code) shows spend and lines accepted per member, and the [Claude Code Analytics API](https://platform.claude.com/docs/en/build-with-claude/claude-code-analytics-api) returns daily per-user metrics programmatically with an [Admin API key](https://platform.claude.com/settings/admin-keys). See [analytics for API customers](/docs/en/analytics#access-analytics-for-api-customers).

#### Rate limit recommendations

When setting up Claude Code for teams, consider these Token Per Minute (TPM) and Request Per Minute (RPM) per-user recommendations based on your organization size:

| Team size | TPM per user | RPM per user |
| - | - | - |
| 1-5 users | 200k-300k | 5-7 |
| 5-20 users | 100k-150k | 2.5-3.5 |
| 20-50 users | 50k-75k | 1.25-1.75 |
| 50-100 users | 25k-35k | 0.62-0.87 |
| 100-500 users | 15k-20k | 0.37-0.47 |
| 500+ users | 10k-15k | 0.25-0.35 |

For example, if you have 200 users, you might request 20k TPM for each user, or 4 million total TPM (200\*20,000 = 4 million).

The TPM per user decreases as team size grows because fewer users tend to use Claude Code concurrently in larger organizations. These rate limits apply at the organization level, not per individual user, which means individual users can temporarily consume more than their calculated share when others aren't actively using the service.

> [!NOTE]
>
> If you anticipate scenarios with unusually high concurrent usage (such as live training sessions with large groups), you may need higher TPM allocations per user.

### Cloud providers

On Amazon Bedrock, Google Cloud's Agent Platform, and Microsoft Foundry, Claude Code is billed per token to your cloud account, and spend controls live in your cloud provider's billing console. Claude Code does not send metrics from your cloud back to Anthropic, so the [analytics dashboards](/docs/en/analytics) and the Claude Code Analytics API do not cover this usage.

For per-user cost attribution, you have three options:

* **OpenTelemetry**: [export metrics](/docs/en/monitoring-usage) from each developer's machine to your own observability stack. This gives you per-user token counts, costs, and tool activity regardless of provider.
* **A Claude apps gateway**: a self-hosted [Claude apps gateway](/docs/en/claude-apps-gateway) provides per-user usage attribution, OTLP metrics with token counts, and [per-user spend limits](/docs/en/claude-apps-gateway-spend-limits) on these providers.
* **An LLM gateway**: route all Claude Code traffic through a proxy that tracks spend per key. Several large enterprises reported using [LiteLLM](/docs/en/llm-gateway), an open-source tool that [tracks spend by key](https://docs.litellm.ai/docs/proxy/virtual_keys#tracking-spend). This project is unaffiliated with Anthropic and has not been audited for security.

### When a developer asks about a limit

Developers usually bring limit questions to their admin, so it helps to know which ceiling they hit. These situations mean different things:

* **"You've hit your session limit" or "You've hit your weekly limit"**: a seat-based usage window on a subscription plan, shared across all models, so the developer can't restore access by switching models with `/model`. The message shows when the window resets. After the model-specific "You've hit your Opus limit" or "You've hit your Sonnet limit" message, switching to a model outside that family with `/model` does keep the developer working. See [usage limit errors](/docs/en/errors#youve-hit-your-session-limit). What the developer can do in the meantime:
  * Run [`/usage-credits`](#add-usage-credits-to-your-subscription) to manage or request usage credits.
  * On Claude Code v2.1.234 or later, [wait and continue the interrupted task automatically after the reset](/docs/en/interactive-mode#wait-for-a-usage-limit-to-reset); that section lists when Claude Code starts the wait on its own and when the developer picks it from `/rate-limit-options`. To control for your fleet whether Claude Code starts that wait on its own, set [`autoContinueAtUsageLimit`](/docs/en/settings-reference#autocontinueatusagelimit) in [managed settings](/docs/en/settings#settings-precedence).
* **"You've hit your individual spend limit", "org's monthly spend limit", or "team's shared budget"**: the developer's request would be billed to usage credits, and those credits have reached a spend limit you set. To let the developer continue, go to [**Organization settings > Usage**](https://claude.ai/admin-settings/usage) and increase the limit the message names. When the message also names a plan reset time, the developer can instead wait until then. See [the error reference](/docs/en/errors#youve-hit-your-monthly-spend-limit) for each variant.
* **A spend limit message from a [Claude apps gateway](/docs/en/claude-apps-gateway)**: spending reached a cap you set on your self-hosted gateway, either the developer's own cap or a shared one. The gateway blocks the developer's requests until you raise the cap, or until the cap resets if it's above \$0. See [gateway spend limits](/docs/en/claude-apps-gateway-spend-limits) for caps, reset schedules, and the message the developer sees.
* **A context or auto-compact warning**: not a usage limit. The conversation has grown close to the session's [auto-compact window](/docs/en/model-config#set-the-auto-compact-window), the threshold where Claude Code summarizes older history to free space. Point the developer at [reduce token usage](#reduce-token-usage).
* **Unexpectedly high spend on an API or cloud-provider plan**: usually traces back to long sessions that were never cleared or to Opus left as the default model. The highest-impact habits to share are clearing between unrelated tasks and matching the model to the job, both covered in [reduce token usage](#reduce-token-usage).

### Agent team token costs

[Agent teams](/docs/en/agent-teams) spawn multiple Claude Code instances, each with its own context window. Token usage scales with the number of active teammates and how long each one runs.

To keep agent team costs manageable:

* Use Sonnet for teammates. It balances capability and cost for coordination tasks.
* Keep teams small.
* Keep spawn prompts focused. Teammates load CLAUDE.md, MCP servers, and skills automatically, but everything in the spawn prompt adds to their context from the start.

## Reduce token usage

Token costs scale with context size: the more context Claude processes, the more tokens you use. Claude Code automatically optimizes costs through [prompt caching](/docs/en/prompt-caching), which reduces costs for repeated content like system prompts, and auto-compaction, which summarizes conversation history when it approaches the [auto-compact window](/docs/en/model-config#set-the-auto-compact-window).

The following strategies help you keep context small and reduce per-message costs.

### Manage context proactively

Use `/usage` to check your current token usage, or [configure your status line](/docs/en/statusline#context-window-usage) to display it continuously.

* **Clear between tasks**: Use `/clear` to start fresh when switching to unrelated work. Stale context wastes tokens on every subsequent message. In the terminal, run `/clear <name>` to name the session you're leaving, then `/resume` to return to it.
* **Add custom compaction instructions**: `/compact Focus on code samples and API usage` tells Claude what to preserve during summarization.

You can also customize compaction behavior in your CLAUDE.md file at the root of your project:

```markdown theme={null}
# Compact instructions

When you are using compact, please focus on test output and code changes
```

### Choose the right model

Start with Opus for most coding and other complex, multi-step work, and switch to Sonnet, which costs less than Opus, for lighter, well-scoped tasks. In the terminal, run `/model` to switch models, which also saves your choice as the default. To switch for this session only, press `s` in the `/model` picker.

A switch to Opus also applies to the [subagents that inherit your session's model](/docs/en/model-config#setting-your-model). For simple subagent tasks, specify `model: haiku` in your [subagent configuration](/docs/en/sub-agents#choose-a-model).

### Reduce MCP server overhead

MCP tool definitions are [deferred by default](/docs/en/mcp#scale-with-mcp-tool-search), so only tool names and server instructions enter context until Claude uses a specific tool. Run `/context` to see what's consuming space.

* **Prefer CLI tools when available**: Tools like `gh`, `aws`, `gcloud`, and `sentry-cli` are still more context-efficient than MCP servers because they don't add any per-tool listing. Claude can run CLI commands directly.
* **Disable unused servers**: Run `/mcp` to see configured servers and disable any you're not actively using.

### Install code intelligence plugins for typed languages

[Code intelligence plugins](/docs/en/plugins/code-intelligence) give Claude precise symbol navigation instead of text-based search, reducing unnecessary file reads when exploring unfamiliar code. A single "go to definition" call replaces what might otherwise be a grep followed by reading multiple candidate files. Installed language servers also report type errors automatically after edits, so Claude catches mistakes without running a compiler.

### Offload processing to hooks and skills

Custom [hooks](/docs/en/hooks) can preprocess data before Claude sees it. Instead of Claude reading a 10,000-line log file to find errors, a hook can grep for `ERROR` and return only matching lines, reducing context from tens of thousands of tokens to hundreds.

This PreToolUse hook trims test output to its last 100 lines:

> [tab] settings.json
>
> Add this to your [settings.json](/docs/en/settings#where-settings-live) to run the hook before every Bash tool call:
>
> ```json theme={null}
> {
>   "hooks": {
>     "PreToolUse": [
>       {
>         "matcher": "Bash",
>         "hooks": [
>           {
>             "type": "command",
>             "command": "~/.claude/hooks/filter-test-output.sh"
>           }
>         ]
>       }
>     ]
>   }
> }
> ```

> [tab] filter-test-output.sh
>
> The hook calls this script. To run it, you need [`jq`](https://jqlang.org/download/) installed. Create the folder with `mkdir -p ~/.claude/hooks`, save the script below as `~/.claude/hooks/filter-test-output.sh`, and make it executable with `chmod +x ~/.claude/hooks/filter-test-output.sh`.
>
> The script checks if the command is a test runner and, if so, keeps only the last 100 lines of its output:
>
> ```bash theme={null}
> #!/bin/bash
> input=$(cat)
> cmd=$(echo "$input" | jq -r '.tool_input.command')
>
> # If running tests, keep only the last 100 lines
> pattern='^(npm test|pytest|go test)( [^;&|<>`$#\\[:cntrl:]]*)?$'
> if [[ "$cmd" =~ $pattern ]]; then
>   filtered_cmd="$cmd 2>&1 | tail -n 100"
>   echo "$input" | jq --arg filtered "$filtered_cmd" \
>     '{hookSpecificOutput: {hookEventName: "PreToolUse", updatedInput: (.tool_input + {command: $filtered})}}'
> else
>   echo "{}"
> fi
> ```

To verify the setup, run `/hooks` and check that the hook appears under PreToolUse. You can also start Claude Code with `claude --debug-file ./claude-debug.txt` and ask Claude to run `npm test`. When the hook rewrites the command, that log file contains a `modified tool input keys` line listing `command` and the other Bash input fields.

A [skill](/docs/en/skills) can give Claude domain knowledge so it doesn't have to explore. For example, a "codebase-overview" skill could describe your project's architecture, key directories, and naming conventions. When Claude invokes the skill, it gets this context immediately instead of spending tokens reading multiple files to understand the structure.

### Move instructions from CLAUDE.md to skills

Your [CLAUDE.md](/docs/en/memory) file is loaded into context at session start. If it contains detailed instructions for specific workflows (like PR reviews or database migrations), those tokens are present even when you're doing unrelated work. [Skills](/docs/en/skills) load on-demand only when invoked, so moving specialized instructions into skills keeps your base context smaller. Aim to keep CLAUDE.md under 200 lines by including only essentials.

### Adjust extended thinking

Extended thinking is enabled by default because it significantly improves performance on complex planning and reasoning tasks. Thinking tokens are billed as output tokens, and the default budget can be tens of thousands of tokens per request depending on the model.

For simpler tasks, you can reduce costs by lowering the [effort level](/docs/en/model-config#adjust-effort-level) with `/effort` or in `/model`. To turn thinking off in `/config` instead, check [which models and providers allow it](/docs/en/model-config#where-you-cant-turn-thinking-off).

On models with a [fixed thinking budget](/docs/en/model-config#adaptive-reasoning-and-fixed-thinking-budgets), you can also lower the budget by setting the `MAX_THINKING_TOKENS` [environment variable](/docs/en/env-vars), for example `MAX_THINKING_TOKENS=8000`. Adaptive-reasoning models ignore nonzero budgets, so use effort levels there instead.

### Delegate verbose operations to subagents

Running tests, fetching documentation, or processing log files can consume significant context. Delegate these to [subagents](/docs/en/sub-agents#isolate-high-volume-operations) so the verbose output stays in the subagent's context while only a summary returns to your main conversation.

The subagent's own requests still draw on your usage. To spend less on them, [choose a smaller model for a subagent](/docs/en/sub-agents#choose-a-model) or [run every subagent on one model](/docs/en/sub-agents#run-every-subagent-on-one-model).

### Manage agent team costs

Agent teams use approximately 7x more tokens than standard sessions when teammates run in plan mode, because each teammate maintains its own context window and runs as a separate Claude instance. Keep team tasks small and self-contained to limit per-teammate token usage. See [agent teams](/docs/en/agent-teams) for details.

### Write specific prompts

Vague requests like "improve this codebase" trigger broad scanning. Specific requests like "add input validation to the login function in auth.ts" let Claude work efficiently with minimal file reads.

### Work efficiently on complex tasks

For longer or more complex work, these habits help avoid wasted tokens from going down the wrong path:

* **Use plan mode for complex tasks**: Start in [plan mode](/docs/en/permission-modes#analyze-before-you-edit-with-plan-mode) before implementation. Claude explores the codebase and proposes an approach for your approval, preventing expensive re-work when the initial direction is wrong.
* **Course-correct early**: If Claude starts heading the wrong direction, press Escape to stop immediately. Use `/rewind` or double-tap Escape to restore conversation and code to a previous checkpoint.
* **Give verification targets**: Include test cases, paste screenshots, or define expected output in your prompt. When Claude can verify its own work, it catches issues before you need to request fixes.
* **Test incrementally**: Write one file, test it, then continue. This catches issues early.

## Background token usage

Session recap and idle compaction can use tokens while you're idle. See [session recap](/docs/en/interactive-mode#session-recap) and [idle compaction](/docs/en/settings-reference#idlecompaction) for when each runs and how to turn it off.

When prompt suggestions are on, Claude Code also sends a short request to the model your session is using after Claude responds, to [suggest your next prompt](/docs/en/interactive-mode#prompt-suggestions). That request reuses the conversation's prompt cache, so it is mostly cache reads plus a few output tokens. Claude Code [skips it while your account is close to or at its usage limit](/docs/en/interactive-mode#when-claude-code-skips-suggestions). To stop these requests, [turn prompt suggestions off](/docs/en/interactive-mode#turn-prompt-suggestions-off).

## Why usage climbs in a long session

A session that has been open for hours can use far more of your plan limits than your activity suggests, usually for one of these reasons:

* **Long context**: Claude reads your full conversation on every request, and each batch of tool results starts another request. With [prompt caching](/docs/en/prompt-caching), Claude Code re-reads that history at the [cached token rate](https://platform.claude.com/docs/en/about-claude/pricing). A one-line question in a session that has been open all day still draws usage for the whole conversation. See [Manage context proactively](#manage-context-proactively) for ways to keep your context small
* **Cache misses**: after a break longer than the [cache lifetime](/docs/en/prompt-caching#cache-lifetime), the next request misses the cache and reprocesses your full context. See [which lifetime your requests get](/docs/en/prompt-caching#which-ttl-each-request-gets) and [the controls for setting it](/docs/en/prompt-caching#choose-the-ttl-yourself)
* **Scheduled tasks**: a [session-scoped scheduled task](/docs/en/scheduled-tasks) fires on its interval while the session is idle, and Claude reads your full context each time
* **Background command check-ins**: if you see `Background command "<description>" is still running`, Claude is checking on a [background command](/docs/en/interactive-mode#background-bash-commands) that stopped producing output while you were away from the terminal. Check-ins on a subagent's commands don't show that message. Each check-in reads the full context. To end check-ins, stop the command from `/tasks`. If you see the message, reply to Claude to end them and keep the command running
* **Cross-session messages**: Claude Code delivers a [message from another of your sessions](/docs/en/cross-session-messaging) as a new turn when this session sits idle, and Claude reads your full context each time. To hold inbound messages instead of delivering them, set [`crossSessionInbound`](/docs/en/settings-reference#crosssessioninbound) to `hold`
* **Goal check-ins**: while background work keeps an active [goal](/docs/en/goal) waiting, Claude Code [asks Claude to check on that work](/docs/en/goal#background-work-defers-evaluation). Each idle check-in is a new turn that reads your full context, at most three per goal between your prompts. To turn check-ins off, set [`CLAUDE_CODE_GOAL_CHECKIN_MINUTES`](/docs/en/env-vars) to `0`
* **Subagents and workflows**: every subagent, and every agent a [dynamic workflow](/docs/en/workflows#cost) spawns, sends its own requests on top of the main conversation's. The [attribution breakdown](#plan-usage-breakdown) shows the subagent share
* **Agent teammates**: each [teammate](#agent-team-token-costs) sends its own requests while it works
* **Compaction**: `/compact` reads the conversation it summarizes, so [compacting a large context](/docs/en/prompt-caching#compacting-the-conversation) is itself a large request. When you want a fresh start instead of continuity, `/clear` costs nothing

To see what to change on a Pro, Max, Ultra, Team, or Enterprise plan, run [`/usage`](#plan-usage-breakdown) at the Claude Code prompt. Its breakdown recommends a change for behaviors behind 10% or more of your recent usage. Those behaviors include long context and cache misses.

## Understanding changes in Claude Code behavior

Claude Code regularly receives updates that may change how features work, including cost reporting. Run `claude --version` to check your current version.

For billing questions about your account, contact Anthropic support. See [How to get support](https://support.claude.com/en/articles/9015913-how-to-get-support) for the steps and who can reach a human agent on each plan.