# Data usage
Source: https://code.claude.com/docs/en/data-usage

Learn about Anthropic's data usage policies for Claude

## Data policies

### Data training policy

**Consumer users (Free, Pro, Max, and Ultra plans)**:
We give you the choice to allow your data to be used to improve future Claude models. We will train new models using data from Free, Pro, Max, and Ultra accounts when this setting is on (including when you use Claude Code from these accounts).

**Commercial users**: (Team and Enterprise plans, API, 3rd-party platforms, and Claude Gov) maintain existing policies: Anthropic does not train generative models using code or prompts sent to Claude Code under commercial terms, unless the customer has chosen to provide their data to us for model improvement (for example, the [Development Partner Program](https://support.claude.com/en/articles/11174108-about-the-development-partner-program)).

### Development Partner Program

If you explicitly opt in to methods to provide us with materials to train on, such as via the [Development Partner Program](https://support.claude.com/en/articles/11174108-about-the-development-partner-program), we may use those materials provided to train our models. An organization admin can expressly opt-in to the Development Partner Program for their organization. Note that this program is available only for Anthropic first-party API, and not for Amazon Bedrock or Google Cloud's Agent Platform users.

### Feedback using the `/feedback` command

If you choose to send us feedback about Claude Code using the `/feedback` command, we may use your feedback to improve our products and services. Transcripts shared via `/feedback`, or via `/bug` and `/share`, which report through the same path, are retained for 5 years.

### Session quality surveys

When you see the "How is Claude doing this session?" prompt in Claude Code, responding to this survey, including selecting "Dismiss", records only your rating. We do not collect or store any conversation transcripts, inputs, outputs, or other session data as part of the rating prompt itself. Unlike thumbs up/down feedback or `/feedback` reports, this session quality survey is a simple product satisfaction metric.

After the rating prompt, you may see a separate follow-up asking "Can Anthropic look at your session transcript to help us improve Claude Code?". This is an optional second step distinct from the rating:

* **Yes**: uploads your conversation transcript, any subagent transcripts, and the raw session log file from disk to Anthropic. Known API key and token patterns are redacted before upload. Source code, file contents, and other conversation content are uploaded as-is. Shared transcripts are retained for up to 6 months. On Amazon Bedrock, Google Cloud's Agent Platform, Microsoft Foundry, and signed-in [Claude apps gateway](/docs/en/claude-apps-gateway) sessions, Yes writes the same payload to a local archive under `~/.claude/feedback-bundles/` instead of uploading; nothing leaves your machine until you forward that file.
* **No**: declines without sending anything
* **Don't ask again**: declines and stops this follow-up from appearing in future sessions

Nothing is uploaded unless you explicitly select **Yes**. Organizations with [zero data retention](/docs/en/zero-data-retention), or where product feedback is disabled by organization policy, or where `CLAUDE_CODE_DISABLE_NONESSENTIAL_TRAFFIC` is set, never see this follow-up. Your responses to this survey, including session transcripts submitted after the rating prompt, do not impact your data training preferences and cannot be used to train our AI models.

To disable these surveys, set `CLAUDE_CODE_DISABLE_FEEDBACK_SURVEY=1`. The survey is also disabled when `DISABLE_TELEMETRY`, `DO_NOT_TRACK`, or `CLAUDE_CODE_DISABLE_NONESSENTIAL_TRAFFIC` is set. Organizations that block nonessential traffic but capture survey responses through their own [OpenTelemetry collector](/docs/en/monitoring-usage) can opt the survey back in by setting `CLAUDE_CODE_ENABLE_FEEDBACK_SURVEY_FOR_OTEL=1`. The survey then logs ratings to the configured collector only. The transcript-share follow-up and all other Anthropic-bound feedback traffic stay disabled. To control frequency instead of disabling, set [`feedbackSurveyRate`](/docs/en/settings-reference#feedbacksurveyrate) in your settings file to a probability between `0` and `1`.

### Data retention

Anthropic retains Claude Code data based on your account type and preferences.

**Consumer users (Free, Pro, Max, and Ultra plans)**:

* Users who allow data use for model improvement: 5-year retention period to support model development and safety improvements
* Users who don't allow data use for model improvement: 30-day retention period
* Privacy settings can be changed at any time at [claude.ai/settings/data-privacy-controls](https://claude.ai/settings/data-privacy-controls).

**Commercial users (Team, Enterprise, and API)**:

* Standard: 30-day retention period
* [Zero data retention](/docs/en/zero-data-retention): available to qualified accounts for Claude Code on Claude for Enterprise. ZDR is not included in the standard Enterprise plan; it is enabled on a per-organization basis by your account team after confirming eligibility
* Local caching: Claude Code clients store session transcripts locally in plaintext under `~/.claude/projects/` for 30 days by default to enable session resumption. Adjust the period with `cleanupPeriodDays`. See [application data](/docs/en/claude-directory#application-data) for what's stored and how to clear it.

  Transcripts of sessions started or most recently continued in Claude Desktop or Cowork are [exempt from that limit by default](/docs/en/claude-directory#cleaned-up-automatically).

You can delete individual cloud sessions at any time. Deleting a session permanently removes the session's event data. For instructions on how to delete sessions, see [Delete sessions](/docs/en/claude-code-on-the-web#delete-sessions).

You can also ask Anthropic to delete its copies of the sessions you ran on your computer with your claude.ai account. Search **Settings** on claude.ai for **Delete sessions stored by Anthropic**, then select **Delete**. Selecting **Delete** can also remove your [Remote Control](/docs/en/remote-control) sessions from [claude.ai/code](https://claude.ai/code). If any remain there or in your [archived sessions](/docs/en/claude-code-on-the-web#find-an-archived-session), [delete them](/docs/en/claude-code-on-the-web#delete-sessions) the same way as cloud sessions.

Learn more about data retention practices in our [Privacy Center](https://privacy.anthropic.com/).

For full details, please review our [Commercial Terms of Service](https://www.anthropic.com/legal/commercial-terms) (for Team, Enterprise, and API users) or [Consumer Terms](https://www.anthropic.com/legal/consumer-terms) (for Free, Pro, Max, and Ultra users) and [Privacy Policy](https://www.anthropic.com/legal/privacy).

## Data access

For all first party users, you can learn more about what data is logged for [local Claude Code](#local-claude-code-data-flow-and-dependencies) and [remote Claude Code](#cloud-execution-data-flow-and-dependencies). [Remote Control](/docs/en/remote-control) sessions follow the local data flow since all execution happens on your machine; while connected, the session transcript is also stored on Anthropic servers to sync the conversation across devices, as described in [Connection and security](/docs/en/remote-control#connection-and-security). Note for remote Claude Code, Claude accesses the repository where you initiate your Claude Code session. Claude does not access repositories that you have connected but have not started a session in.

## Local Claude Code: Data flow and dependencies

The diagram below shows how Claude Code connects to external services during installation and normal operation. Solid lines indicate required connections, while dashed lines represent optional or user-initiated data flows.

![Diagram showing Claude Code's external connections: install/update connects to the distribution server, and user requests connect to Anthropic's Console auth and public-api, with optional telemetry flows carrying metrics and error reports to Anthropic and third-party services. Feedback sent with /feedback goes to Google Cloud Storage and optionally creates a GitHub issue](https://mintcdn.com/claude-code/gL7ZNMqlDOLl_1GR/images/claude-code-data-flow.svg?fit=max\&auto=format\&n=gL7ZNMqlDOLl_1GR\&q=85\&s=edc3b9dc49e97cadd7dcd868da5b8a4e)

Claude Code runs locally. To interact with the LLM, Claude Code sends data over the network. This data includes all user prompts and model outputs, encrypted in transit via TLS 1.2+. Claude Code is compatible with most popular VPNs and LLM proxies.

Encryption at rest depends on your model provider:

| Provider | Encryption at rest |
| - | - |
| Anthropic API | Infrastructure-level disk encryption (AES-256). Enable [Zero Data Retention](/docs/en/zero-data-retention) for no server-side persistence. |
| Amazon Bedrock | AES-256 with AWS-managed keys. Customer-managed keys available via AWS KMS. |
| Google Cloud's Agent Platform | Google-managed encryption keys. CMEK available. |
| Microsoft Foundry | Depends on the deployment's [hosting option](https://platform.claude.com/docs/en/build-with-claude/claude-in-microsoft-foundry#hosting-options). For Hosted on Azure deployments, see [where data is processed and stored](https://platform.claude.com/docs/en/build-with-claude/claude-in-microsoft-foundry#hosting-options). For Hosted on Anthropic deployments, requests route to Anthropic infrastructure with AES-256 disk encryption. |

Claude Code is built on Anthropic's APIs. For details on API security controls, including API logging procedures, see the compliance artifacts in the [Anthropic Trust Center](https://trust.anthropic.com).

### Cloud execution: Data flow and dependencies

[Cloud sessions](/docs/en/claude-code-on-the-web) run their shell commands and file edits in Anthropic-managed virtual machines by default. Sessions your organization routes to a [self-hosted environment](/docs/en/self-hosted-environments) run on infrastructure you control. For what stays on your machines and what still goes to Anthropic, see [What stays on your infrastructure](/docs/en/self-hosted-environments#what-stays-on-your-infrastructure). In Anthropic-hosted cloud sessions:

* **Code and data storage:** Your repository is cloned into the session's isolated VM. Anthropic stores the session transcript so you can return to the session later. Code and session data are subject to the [retention and usage policies](#data-retention) for your account type
* **Credentials:** GitHub credentials are stored encrypted on Anthropic's servers and never enter the VM. GitHub traffic from the VM goes through an Anthropic proxy that attaches them on the server side
* **Network traffic:** Outbound traffic from the session's VM goes through a [security proxy](/docs/en/cloud-environments#security-proxy) for logging and abuse prevention
* **Session data:** Prompts, code changes, and outputs follow the same data policies as local Claude Code usage

For security details about cloud execution, see [Security](/docs/en/security#cloud-execution-security).

## Telemetry services

Claude Code sends two kinds of operational telemetry: usage metrics and error reports. You can turn each off individually with the environment variables below, or disable all non-essential traffic at once by setting `CLAUDE_CODE_DISABLE_NONESSENTIAL_TRAFFIC`. Setting `DISABLE_TELEMETRY` or `CLAUDE_CODE_DISABLE_NONESSENTIAL_TRAFFIC` also disables feature-flag evaluation, which can make [Remote Control](/docs/en/remote-control#requirements) unavailable; `DISABLE_ERROR_REPORTING` doesn't.

**Metrics**: latency, reliability, and usage patterns, sent to Anthropic and to third-party logging infrastructure over TLS. Metrics never include your code, prompts, or file paths. Set `DISABLE_TELEMETRY=1` to opt out.

**Error reports**: error messages and stack traces from Claude Code's own internals, sent to a third-party error tracking service over TLS. Claude Code redacts known patterns of secrets, file paths, email addresses, and other personal information before anything leaves your machine. Set `DISABLE_ERROR_REPORTING=1` to opt out.

Error reporting is on only when all of these apply:

* you sign in with a Claude Pro, Max, or Ultra subscription
* you're running Claude Code v2.1.198 or later
* you're connecting directly to the Claude API
* your organization doesn't have a zero data retention or HIPAA agreement

When you run the `/feedback` command, a copy of your conversation history including code is sent to Anthropic. The `/bug` and `/share` commands submit through the same path.

Before submitting a report from the feedback dialog, you choose how much history to include:

* The current session only, which is the default
* The current session plus other sessions from the same project over the last 24 hours or 7 days

The data is encrypted in transit via TLS and stored in Google Cloud Storage, which encrypts stored data at rest by default. Optionally, a GitHub issue is created in the public repository. To opt out, set the `DISABLE_FEEDBACK_COMMAND` environment variable to `1`.

When you use a third-party provider such as Amazon Bedrock or Google Cloud's Agent Platform, or have no Anthropic credentials configured, `/feedback` writes the report to a local archive under `~/.claude/feedback-bundles/` instead of sending it to Anthropic. Known API key and token patterns are redacted before the archive is written. Nothing leaves your machine until you send that file to your Anthropic account representative or attach it to a support request.

## Default behaviors by API provider

By default, error reporting, telemetry, and bug reporting are disabled when using Amazon Bedrock, Google Cloud's Agent Platform, Microsoft Foundry, or Claude Platform on AWS. Session quality surveys and the WebFetch domain safety check are exceptions and run regardless of provider. On a signed-in [Claude apps gateway](/docs/en/claude-apps-gateway) session, usage analytics, error reporting, and survey ratings to Anthropic are disabled by the gateway credential itself, with no setting to re-enable them. You can opt out of all non-essential traffic, including surveys, at once by setting `CLAUDE_CODE_DISABLE_NONESSENTIAL_TRAFFIC`. This variable doesn't affect the WebFetch check or official plugin marketplace auto-install; each has its own opt-out: `skipWebFetchPreflight` in [settings](/docs/en/settings) for WebFetch, and `CLAUDE_CODE_DISABLE_OFFICIAL_MARKETPLACE_AUTOINSTALL` for the marketplace. Here are the full default behaviors:

| Service | Claude API | Google Cloud's Agent Platform API | Amazon Bedrock API | Microsoft Foundry API | Claude Platform on AWS |
| - | - | - | - | - | - |
| **Metrics** | Default on. `DISABLE_TELEMETRY=1` to disable. | Default off. `CLAUDE_CODE_USE_VERTEX` must be 1. | Default off. `CLAUDE_CODE_USE_BEDROCK` must be 1. | Default off. `CLAUDE_CODE_USE_FOUNDRY` must be 1. | Default off. `CLAUDE_CODE_USE_ANTHROPIC_AWS` must be 1. |
| **Error reports** | On for Pro, Max, and Ultra sign-ins on v2.1.198+, otherwise off. `DISABLE_ERROR_REPORTING=1` to disable. | Default off. `CLAUDE_CODE_USE_VERTEX` must be 1. | Default off. `CLAUDE_CODE_USE_BEDROCK` must be 1. | Default off. `CLAUDE_CODE_USE_FOUNDRY` must be 1. | Default off. `CLAUDE_CODE_USE_ANTHROPIC_AWS` must be 1. |
| **Claude API (`/feedback` reports)** | Default on. `DISABLE_FEEDBACK_COMMAND=1` to disable. | Default off. `CLAUDE_CODE_USE_VERTEX` must be 1. | Default off. `CLAUDE_CODE_USE_BEDROCK` must be 1. | Default off. `CLAUDE_CODE_USE_FOUNDRY` must be 1. | Default off. `CLAUDE_CODE_USE_ANTHROPIC_AWS` must be 1. |
| **Session quality surveys** | Default on. `CLAUDE_CODE_DISABLE_FEEDBACK_SURVEY=1` to disable. | Default on. `CLAUDE_CODE_DISABLE_FEEDBACK_SURVEY=1` to disable. | Default on. `CLAUDE_CODE_DISABLE_FEEDBACK_SURVEY=1` to disable. | Default on. `CLAUDE_CODE_DISABLE_FEEDBACK_SURVEY=1` to disable. | Default on. `CLAUDE_CODE_DISABLE_FEEDBACK_SURVEY=1` to disable. |
| **WebFetch domain safety check** | Default on. `skipWebFetchPreflight: true` in [settings](/docs/en/settings) to disable. | Default on. `skipWebFetchPreflight: true` in [settings](/docs/en/settings) to disable. | Default on. `skipWebFetchPreflight: true` in [settings](/docs/en/settings) to disable. | Default on. `skipWebFetchPreflight: true` in [settings](/docs/en/settings) to disable. | Default on. `skipWebFetchPreflight: true` in [settings](/docs/en/settings) to disable. |

All environment variables can be checked into `settings.json` (see [settings reference](/docs/en/settings-reference)).

When a host platform sets `CLAUDE_CODE_PROVIDER_MANAGED_BY_HOST`, metrics default to on for Google Cloud's Agent Platform, Amazon Bedrock, Microsoft Foundry, and Claude Platform on AWS, and follow the standard `DISABLE_TELEMETRY` opt-out. Error reporting and `/feedback` reports remain off by default on those providers.

### WebFetch domain safety check

Before fetching a URL, the WebFetch tool sends the requested hostname to `api.anthropic.com` to check it against a safety blocklist maintained by Anthropic. Only the hostname is sent, not the full URL, path, or page contents. Claude Code caches a hostname that passes the check for five minutes, and re-checks a blocked or failed hostname on the next request.

This check runs regardless of which model provider you use and is not affected by `CLAUDE_CODE_DISABLE_NONESSENTIAL_TRAFFIC`. If your network blocks `api.anthropic.com`, WebFetch requests fail until you either allowlist the domain or set `skipWebFetchPreflight: true` in [settings](/docs/en/settings). Disabling the check means WebFetch attempts to retrieve any URL without consulting the blocklist, so combine it with [`WebFetch` permission rules](/docs/en/permissions#webfetch) if you need to restrict which domains Claude can reach.