# Development containers
Source: https://code.claude.com/docs/en/devcontainer

Run Claude Code inside a dev container for consistent, isolated environments across your team.

A [development container](https://containers.dev/), or dev container, lets you define an identical, isolated environment that every engineer on your team can run. With Claude Code installed in that container, commands Claude runs execute inside it rather than on the host machine, while edits to your project files appear in your local repository as you work.

This page covers [installing Claude Code in a dev container](#add-claude-code-to-your-dev-container), then a set of self-contained configuration topics: persisting authentication across rebuilds, enforcing organization policy, restricting network egress, and running without permission prompts. Read the ones that match your setup.

> [!WARNING]
>
> While the dev container provides substantial protections, no system is completely immune to all attacks.
> When executed with `--dangerously-skip-permissions`, dev containers do not prevent a malicious project from exfiltrating anything accessible inside the container, including the Claude Code credentials stored in [`~/.claude`](/docs/en/claude-directory).
> Only use dev containers when developing with trusted repositories, and monitor Claude's activities.
> Avoid mounting host secrets such as `~/.ssh` or cloud credential files into the container; prefer repository-scoped or short-lived tokens.

> [accordion] How dev containers work with your editor
>
> ![Diagram showing an editor on the host connecting to a Docker dev container. Claude Code, the terminal, and build tools run inside the container. The host repository is bind-mounted into the container as the workspace.](https://mintcdn.com/claude-code/gL7ZNMqlDOLl_1GR/images/devcontainer-architecture.svg?fit=max\&auto=format\&n=gL7ZNMqlDOLl_1GR\&q=85\&s=5d77e61d125620732a3ea86d5c298171)
>
> A dev container runs as a Docker container, either on your machine or on a cloud host such as GitHub Codespaces. An editor that supports the Dev Containers spec, such as VS Code, GitHub Codespaces, a JetBrains IDE, or Cursor, connects to that container: you browse and edit files in the editor as usual, but the integrated terminal, language servers, and build tools all run inside the container rather than on your host. Editors without dev container support, such as plain Vim, are not part of this workflow.
>
> Claude Code runs inside the container, so it sees the same files, dependencies, and tools as the rest of your project's toolchain. In VS Code you can use either the [Claude Code extension panel](/docs/en/vs-code) or run `claude` in the integrated terminal; both run inside the container and share the same `~/.claude` configuration.

## Add Claude Code to your dev container

Claude Code installs into any dev container through the [Claude Code Dev Container Feature](https://github.com/anthropics/devcontainer-features/tree/main/src/claude-code).

The settings work with any tool that supports the Dev Containers spec, such as VS Code, GitHub Codespaces, or JetBrains IDEs. The steps below use VS Code as an example.

When you open the container in VS Code or Codespaces, the feature also adds the Claude Code VS Code extension; other editors ignore that part.

> [!TIP]
>
> New to dev containers? The [VS Code Dev Containers tutorial](https://code.visualstudio.com/docs/devcontainers/tutorial) walks through installing Docker, the extension, and opening your first container. For a fuller hardened example with a firewall and persistent volumes, see [Try the reference container](#try-the-reference-container).

**1. Create or update devcontainer.json**

Save the following as `.devcontainer/devcontainer.json` in your repository, or add the `features` block to your existing file.

The version tag at the end, such as `:1.0`, pins the feature's install script, not the Claude Code release. The feature installs the latest Claude Code, and Claude Code auto-updates itself inside the container by default.

To pin the CLI version or disable auto-update, see [Enforce organization policy](#enforce-organization-policy).

```json .devcontainer/devcontainer.json theme={null}
{
  "image": "mcr.microsoft.com/devcontainers/base:ubuntu",
  "features": {
    "ghcr.io/anthropics/devcontainer-features/claude-code:1.0": {}
  }
}
```

Replace the `image` line with your project's base image or remove it if your existing file uses a Dockerfile.

The Claude Code feature installs Node.js itself when the base image doesn't provide it. If that install fails and the build stops with `Failed to install Node.js and npm`, add `"ghcr.io/devcontainers/features/node:1": {}` to the `features` block above the Claude Code feature and rebuild.

**2. Rebuild the container**

Open the VS Code Command Palette with `Cmd+Shift+P` on Mac or `Ctrl+Shift+P` on Windows and Linux, and run **Dev Containers: Rebuild Container**.

For other tools, follow that tool's rebuild action: see [rebuilding in GitHub Codespaces](https://docs.github.com/en/codespaces/developing-in-a-codespace/rebuilding-the-container-in-a-codespace), the [Dev Containers CLI](https://github.com/devcontainers/cli), or your IDE's dev container documentation.

**3. Sign in to Claude Code**

Open a terminal in the rebuilt container and run `claude`, then follow the authentication prompt.

What you see at the authentication prompt depends on your provider:

* **Anthropic**: sign in through a browser with your Claude or Anthropic Console account
* **[Amazon Bedrock, Google Cloud's Agent Platform, or Microsoft Foundry](/docs/en/third-party-integrations)**: Claude Code uses your cloud provider credentials

For cloud providers, pass credentials into the container as environment variables through `containerEnv`, a Codespaces secret, or your cloud's workload identity rather than mounting credential files from the host. See [Amazon Bedrock](/docs/en/amazon-bedrock), [Google Cloud's Agent Platform](/docs/en/google-vertex-ai), or [Microsoft Foundry](/docs/en/microsoft-foundry) for the credential chain Claude Code reads.

See [Choose your API provider](/docs/en/admin-setup#choose-your-api-provider) to decide which path fits your organization.

> [!NOTE]
>
> For the Anthropic sign-in: if no browser opens, or it signs you in and then shows a `localhost` connection error, use the login URL shown above the terminal's paste prompt. Copy it into your browser, sign in there, then paste the code the browser shows into that prompt. If pasting does nothing, see [OAuth login fails in WSL2, SSH, or containers](/docs/en/troubleshoot-install#oauth-login-fails-in-wsl2-ssh-or-containers).

## Persist authentication and settings across rebuilds

By default, the container's home directory is discarded on rebuild, so engineers must sign in again each time. Claude Code stores its authentication token, user settings, and session history under the [`~/.claude`](/docs/en/claude-directory) directory. It stores your account details, personal MCP servers, and per-project trust in a separate file outside that directory: [`~/.claude.json`](/docs/en/settings-reference#global-config-settings).

To keep the directory and the file, mount a named volume at `~/.claude` and set [`CLAUDE_CONFIG_DIR`](/docs/en/env-vars) to the same path so Claude Code writes `.claude.json` inside the volume. The following example mounts the volume and sets `CLAUDE_CONFIG_DIR` for a container whose `remoteUser` is `node`:

```json devcontainer.json theme={null}
"mounts": [
  "source=claude-code-config,target=/home/node/.claude,type=volume"
],
"containerEnv": {
  "CLAUDE_CONFIG_DIR": "/home/node/.claude"
}
```

Replace `/home/node` with the home directory of your container's `remoteUser`. If you already set `containerEnv`, for example in [Enforce organization policy](#enforce-organization-policy), add `CLAUDE_CONFIG_DIR` to that object rather than adding a second one.

> [!NOTE]
>
> If Claude Code repeats first-launch setup after each rebuild despite the mounted volume, check that `containerEnv` in `devcontainer.json` sets `CLAUDE_CONFIG_DIR` to the volume's mount path. Without `CLAUDE_CONFIG_DIR`, `~/.claude.json` stays in the home directory and is discarded on rebuild, along with its record that you completed setup.

To isolate state per project rather than sharing one volume across all repositories, include the `${devcontainerId}` variable in the source name. The [reference configuration](https://github.com/anthropics/claude-code/blob/main/.devcontainer/devcontainer.json) uses `source=claude-code-config-${devcontainerId}` for this purpose.

In GitHub Codespaces, `~/.claude` persists when you stop and start a codespace but is cleared when you rebuild the container, so the configuration above applies there too.

To carry authentication across codespaces, store `ANTHROPIC_API_KEY` or a `CLAUDE_CODE_OAUTH_TOKEN` from [`claude setup-token`](/docs/en/authentication#generate-a-long-lived-token) as a [Codespaces secret](https://docs.github.com/en/codespaces/managing-your-codespaces/managing-your-account-specific-secrets-for-github-codespaces). Codespaces exposes secrets as environment variables inside the container automatically.

## Enforce organization policy

A dev container is a convenient place to apply organization policy, because the same image and configuration run on every engineer's machine.

Claude Code reads `/etc/claude-code/managed-settings.json` on Linux and applies it at the highest precedence in the [settings hierarchy](/docs/en/settings#settings-precedence). Copy the file into place from your Dockerfile:

```dockerfile Dockerfile theme={null}
RUN mkdir -p /etc/claude-code
COPY managed-settings.json /etc/claude-code/managed-settings.json
```

Because the Dockerfile lives in the repository, anyone with write access can change or remove this step. To keep policy out of the repository, deliver managed settings through [server-managed settings](/docs/en/server-managed-settings) instead. See [managed settings files](/docs/en/managed-settings#delivery-mechanisms) for the available keys and the other delivery paths.

To set [environment variables](/docs/en/env-vars) that apply to every Claude Code session in the container, add them to `containerEnv` in your `devcontainer.json`. The following example opts out of telemetry and error reporting and prevents Claude Code from auto-updating after install:

```json devcontainer.json theme={null}
"containerEnv": {
  "CLAUDE_CODE_DISABLE_NONESSENTIAL_TRAFFIC": "1",
  "DISABLE_AUTOUPDATER": "1"
}
```

`CLAUDE_CODE_DISABLE_NONESSENTIAL_TRAFFIC` also disables the feature-flag evaluation that [Remote Control](/docs/en/remote-control#requirements) and the other [features that need feature-flag fetching](/docs/en/env-vars#features-that-need-feature-flag-fetching) depend on, so sessions in the container can't use them.

The Dev Container Feature always installs the latest Claude Code release. To pin a specific Claude Code version for reproducible builds, install it from your Dockerfile with `npm install -g @anthropic-ai/claude-code@X.Y.Z` instead of using the feature, and set `DISABLE_AUTOUPDATER` to `1` in `containerEnv`.

For the full list of policy controls including permission rules, tool restrictions, and MCP server allowlists, see [Set up Claude Code for your organization](/docs/en/admin-setup).

To make [MCP servers](/docs/en/mcp) available inside the container, define them at [project scope](/docs/en/mcp#mcp-installation-scopes) in a `.mcp.json` file at the repository root so they are checked in alongside your dev container configuration. Install any binaries that local stdio servers depend on in your Dockerfile, and add remote server domains to your network allowlist.

## Restrict network egress

You can limit the container's outbound traffic to only the domains Claude Code needs. See [Network access requirements](/docs/en/network-config#network-access-requirements) for the inference and authentication domains, and [Telemetry services](/docs/en/data-usage#telemetry-services) for the optional telemetry and error reporting connections and how to disable them.

The reference container includes an [`init-firewall.sh`](https://github.com/anthropics/claude-code/blob/main/.devcontainer/init-firewall.sh) script that limits outbound traffic to the destinations the script allows. Running a firewall inside a container requires extra permissions, so the reference adds the `NET_ADMIN` and `NET_RAW` capabilities through `runArgs`. The firewall script and these capabilities are not required for Claude Code itself: you can leave them out and rely on your own network controls instead.

## Run without permission prompts

Because the container runs Claude Code as a non-root user and confines command execution to the container, you can pass `--dangerously-skip-permissions` for unattended operation. The CLI rejects this flag when launched as root, so confirm `remoteUser` is set to a non-root account.

Skipping permission prompts removes your opportunity to review tool calls before they run. Claude can still modify any file in the bind-mounted workspace, which appears directly on your host, and reach anything the container's network policy allows. Pair this flag with the [network egress restrictions](#restrict-network-egress) above to limit what a bypassed session can reach.

If you want fewer prompts without disabling safety checks, consider [auto mode](/docs/en/permission-modes#eliminate-prompts-with-auto-mode) instead, which has a classifier review actions before they run. To prevent engineers from using `--dangerously-skip-permissions` at all, set `permissions.disableBypassPermissionsMode` to `"disable"` in [managed settings](/docs/en/settings-reference#permission-settings).

## Try the reference container

The [`anthropics/claude-code`](https://github.com/anthropics/claude-code/tree/main/.devcontainer) repository includes an example dev container that combines the CLI, the egress firewall, persistent volumes, and a Zsh-based shell. It is provided as a working example rather than a maintained base image; use it to see how the pieces fit together before applying them to your own configuration.

To run Claude Code in the reference container, follow these steps:

1. Install VS Code and the [Dev Containers extension](https://marketplace.visualstudio.com/items?itemName=ms-vscode-remote.remote-containers).
2. Clone the [Claude Code repository](https://github.com/anthropics/claude-code) and open it in VS Code.
3. When prompted, click **Reopen in Container**, or run **Dev Containers: Reopen in Container** from the Command Palette.
4. Once the container finishes building, open a terminal with `` Ctrl+` `` and run `claude` to sign in and start your first session.

To use this configuration with your own project, copy the `.devcontainer/` directory into your repository and adjust the Dockerfile for your toolchain, or return to [Add Claude Code to your dev container](#add-claude-code-to-your-dev-container) to add only the feature to a setup you already have.

The reference configuration consists of three files. None of them are required when you add Claude Code to your own dev container through the feature, but they show one way to combine the pieces.

| File | Purpose |
| - | - |
| [`devcontainer.json`](https://github.com/anthropics/claude-code/blob/main/.devcontainer/devcontainer.json) | Volume mounts, `runArgs` capabilities, VS Code extensions, and `containerEnv` |
| [`Dockerfile`](https://github.com/anthropics/claude-code/blob/main/.devcontainer/Dockerfile) | Base image, development tools, and the Claude Code install |
| [`init-firewall.sh`](https://github.com/anthropics/claude-code/blob/main/.devcontainer/init-firewall.sh) | Limits outbound network traffic to the destinations the script allows |

## Next steps

Once Claude Code is running in your dev container, the pages below cover the rest of an organization rollout: choosing an authentication path, delivering managed policy outside the repository, monitoring usage, and understanding what Claude Code stores and sends.

* [Set up Claude Code for your organization](/docs/en/admin-setup): choose an authentication provider, decide how policy reaches devices, and plan the rollout
* [Server-managed settings](/docs/en/server-managed-settings): deliver managed policy from the claude.ai admin console, outside the repository
* [Monitor usage and audit activity](/docs/en/monitoring-usage): export OpenTelemetry metrics and review what your team is running
* [Network access requirements](/docs/en/network-config#network-access-requirements): the full domain allowlist for proxies and firewalls
* [Telemetry services and opt-out](/docs/en/data-usage#telemetry-services): what Claude Code sends by default and the environment variables that disable it
* [Explore the `.claude` directory](/docs/en/claude-directory): what the volume mount holds, including credentials, settings, and session history
* [Sandbox environments](/docs/en/sandbox-environments): compare dev containers with the built-in Bash sandbox, custom containers, and VMs
* [Security model](/docs/en/security): how Claude Code's permission system, sandboxing, and prompt-injection protections fit together
* [Permission modes](/docs/en/permission-modes): the full range from plan mode to auto mode to bypass, and when to use each