# Feature availability
Source: https://code.claude.com/docs/en/feature-availability

Compare which Claude Code features work on each Anthropic subscription plan, the Anthropic Console, and cloud providers such as Amazon Bedrock and Google Cloud.

The Claude Code CLI works on every provider. For setup instructions per provider, see the [Enterprise deployment overview](/docs/en/third-party-integrations). To skip straight to what is missing on your provider, see the [summary by provider](#summary-by-provider) tabs.

In the tables below, ✓ means available, ✗ means not available, and "See note" links to a footnote for partial support. A qualifier after ✓ narrows availability to that subset, and "Admin-enabled" means the feature is off until an organization admin turns it on.

## Availability by model provider

How you authenticate determines which features Claude Code can reach. For a single list of what is missing on your provider, see the [summary by provider](#summary-by-provider) tabs. To find your column in the tables:

* **Claude subscription**: you sign in with a claude.ai account on the Pro, Max, Ultra, Team, or Enterprise plan
* **Anthropic Console**: you authenticate with an Anthropic API key or by [signing in to a Console account without one](/docs/en/authentication#sign-in-without-an-api-key)
* **Amazon Bedrock**: you use Claude models from the Amazon Bedrock model catalog and set `CLAUDE_CODE_USE_BEDROCK`. The [Mantle endpoint](/docs/en/amazon-bedrock#use-the-mantle-endpoint) (`CLAUDE_CODE_USE_MANTLE`) is covered by this column
* **Claude Platform on AWS**: you bought Claude through AWS Marketplace but call the Anthropic API, and set `CLAUDE_CODE_USE_ANTHROPIC_AWS`
* **Google Cloud (Anthropic managed)**: you use [Claude Models on Google Cloud (Anthropic managed)](/docs/en/claude-models-on-google-cloud-anthropic-managed) and set `CLAUDE_CODE_USE_ANTHROPIC_GOOGLE_CLOUD`. You reach the Anthropic-operated Claude API through your Google Cloud project. To tell the two Google Cloud offerings apart, see [Which offering are you using?](https://platform.claude.com/docs/en/build-with-claude/claude-models-on-google-cloud/overview#which-offering-are-you-using)
* **Google Cloud (Google managed)**: Google-operated as part of Google Cloud's Agent Platform, formerly Vertex AI; you set `CLAUDE_CODE_USE_VERTEX` and use Claude Models on Google Cloud (Google managed)
* **Microsoft Foundry**: Anthropic-operated; you set `CLAUDE_CODE_USE_FOUNDRY`

### Features available on every provider

These work on every provider:

* [CLI](/docs/en/quickstart) and [Agent SDK](/docs/en/agent-sdk/overview)
* [VS Code](/docs/en/vs-code) and [JetBrains](/docs/en/jetbrains) extensions
* [Subagents](/docs/en/sub-agents), [hooks](/docs/en/hooks-guide), [commands](/docs/en/commands), and [skills](/docs/en/skills)
* [CLAUDE.md memory](/docs/en/memory), [plugins](/docs/en/plugins/overview), and [MCP servers](/docs/en/mcp)
* [Checkpoints](/docs/en/checkpointing), [sandboxing](/docs/en/sandboxing), and [Workflows](/docs/en/workflows)
* [OpenTelemetry metrics](/docs/en/monitoring-usage) and the [managed settings file](/docs/en/managed-settings#delivery-mechanisms)

These have provider-specific differences:

* **MCP servers**: [connectors from claude.ai](/docs/en/mcp#use-mcp-servers-from-claude-ai) load only when your claude.ai subscription is the active authentication method. [Tool search](/docs/en/mcp#configure-tool-search) isn't supported on Microsoft Foundry [deployments hosted on Azure](https://platform.claude.com/docs/en/build-with-claude/claude-in-microsoft-foundry#hosting-options). On Google Cloud (Google managed), tool search isn't supported on models earlier than Claude Opus 4.5, Claude Sonnet 4.5, and Claude Haiku 4.5
* **Subagents**: when the parent conversation runs Fable, the built-in [Explore subagent](/docs/en/sub-agents#built-in-subagents) runs on Opus with a Claude subscription, an Anthropic Console account, or an [LLM gateway](/docs/en/llm-gateway) reached through `ANTHROPIC_BASE_URL`. On other providers, including Claude Platform on AWS, it runs on Fable
* **[Commands](/docs/en/commands#all-commands)**:
  * `/design-sync` and `/import` with its `claude import` subcommand form are unavailable on cloud providers and through a [Claude apps gateway](/docs/en/claude-apps-gateway#availability-and-limitations)
  * `/voice` requires a claude.ai account
  * `/list-agents` and its alias `/peers` are available only in sessions where [cross-session messaging is enabled](/docs/en/cross-session-messaging#availability)

### Features that require a Claude subscription

These require signing in with a claude.ai account and are not reachable with an Anthropic Console API key or from a third-party provider:

* [Cloud sessions](/docs/en/claude-code-on-the-web) and Claude Code on mobile
* [Claude Code Desktop](/docs/en/desktop)
* [Cloud scheduled tasks](/docs/en/routines) (`/schedule`)
* [Ultrareview](/docs/en/ultrareview)
* [Code Review](/docs/en/code-review): Team and Enterprise plans
* [PR Steward](/docs/en/pr-steward): Team and Enterprise plans
* [Claude Approvals](/docs/en/approvals): Team and Enterprise plans
* [Remote Control](/docs/en/remote-control)
* [MCP events](/docs/en/mcp#mcp-events)
* [Chrome extension](/docs/en/chrome)
* [Computer use](/docs/en/computer-use)
* [Artifacts](/docs/en/artifacts): Pro, Max, Ultra, Team, and Enterprise plans
* [Voice dictation](/docs/en/voice-dictation)
* The [`/access` command](/docs/en/commands#all-commands)
* The [`/eval-builder` command](/docs/en/eval-builder)

Desktop is the partial exception: [gateway routing can be configured in the app or by an administrator](/docs/en/llm-gateway-connect#desktop-app). [Claude Desktop on 3P](https://claude.com/docs/third-party/claude-desktop/overview) also runs the Code tab on [its supported cloud providers](https://claude.com/docs/third-party/claude-desktop/configuration#inferenceprovider) or a self-hosted LLM gateway. It also runs the Code tab on the [Claude API](https://claude.com/docs/third-party/claude-desktop/claude-api) with an Anthropic Console API key. For per-plan availability of these features, see [Availability by subscription plan](#availability-by-subscription-plan).

### CLI capabilities that vary by provider

These features work in the local CLI but depend on a server-side capability that not every provider exposes.

<table>
  <thead>
    <tr>
      <th>Feature</th>
      <th>Claude subscription</th>
      <th>Anthropic Console</th>
      <th>Amazon Bedrock</th>
      <th>Claude Platform on AWS</th>
      <th>Google Cloud (Anthropic managed)</th>
      <th>Google Cloud (Google managed)</th>
      <th>Microsoft Foundry</th>
    </tr>
  </thead>

  <tbody>
    <tr>
      <td>[Web search](/docs/en/tools-reference#websearch-tool-behavior)</td>
      <td>✓</td>
      <td>✓</td>
      <td>✗</td>
      <td>✓</td>
      <td>✓</td>
      <td>See note <sup>[1](#fn1)</sup></td>
      <td>✓</td>
    </tr>

    <tr>
      <td>[Fast mode](/docs/en/fast-mode)</td>
      <td>✓ ([Owner-enabled](/docs/en/fast-mode#enable-fast-mode-for-your-organization) on Team and Enterprise)</td>
      <td>✓ (Opus 5 needs provisioning)</td>
      <td>✗</td>
      <td>✗</td>
      <td>✓ ([With conditions](/docs/en/fast-mode#use-fast-mode-on-claude-models-on-google-cloud-anthropic-managed))</td>
      <td>✓ ([With conditions](/docs/en/fast-mode#use-fast-mode-on-agent-platform))</td>
      <td>✗</td>
    </tr>

    <tr>
      <td>[Auto mode](/docs/en/auto-mode-config)</td>
      <td>✓</td>
      <td>✓</td>
      <td>✓ <sup>[2](#fn2)</sup></td>
      <td>✓</td>
      <td>✓</td>
      <td>✓ <sup>[2](#fn2)</sup></td>
      <td>✓ <sup>[2](#fn2)</sup></td>
    </tr>

    <tr>
      <td>[Advisor](/docs/en/advisor) (deprecated): turns off starting in January 2027</td>
      <td>✓</td>
      <td>✓</td>
      <td>✗</td>
      <td>✓ (Claude Code v2.1.300 or later)</td>
      <td>✓ (Claude Code v2.1.300 or later)</td>
      <td>✗</td>
      <td>✗</td>
    </tr>

    <tr>
      <td>[Code Mode](/docs/en/code-mode)</td>
      <td>✓ (experimental, [requirements apply](/docs/en/code-mode#requirements))</td>
      <td>✓ (experimental, [requirements apply](/docs/en/code-mode#requirements))</td>
      <td>✓ (experimental, [requirements apply](/docs/en/code-mode#requirements))</td>
      <td>✓ (experimental, [requirements apply](/docs/en/code-mode#requirements))</td>
      <td>✓ (experimental, [requirements apply](/docs/en/code-mode#requirements))</td>
      <td>✓ (experimental, [requirements apply](/docs/en/code-mode#requirements))</td>
      <td>✓ (experimental, [requirements apply](/docs/en/code-mode#requirements))</td>
    </tr>

    <tr>
      <td>[Cross-session messaging](/docs/en/cross-session-messaging)</td>
      <td>✓ <sup>[5](#fn5)</sup></td>
      <td>✓ (same machine) <sup>[5](#fn5)</sup></td>
      <td>✓ (same machine) <sup>[5](#fn5)</sup></td>
      <td>✓ (same machine) <sup>[5](#fn5)</sup></td>
      <td>✓ (same machine) <sup>[5](#fn5)</sup></td>
      <td>✓ (same machine) <sup>[5](#fn5)</sup></td>
      <td>✓ (same machine) <sup>[5](#fn5)</sup></td>
    </tr>

    <tr>
      <td>[Channels](/docs/en/channels)</td>
      <td>✓</td>
      <td>✓</td>
      <td>✗</td>
      <td>✗</td>
      <td>✗</td>
      <td>✗</td>
      <td>✗</td>
    </tr>

    <tr>
      <td>[GitHub Actions](/docs/en/github-actions)</td>
      <td>✓</td>
      <td>✓</td>
      <td>✓</td>
      <td>✗</td>
      <td>✗</td>
      <td>✓</td>
      <td>✓</td>
    </tr>

    <tr>
      <td>[GitLab CI/CD](/docs/en/gitlab-ci-cd)</td>
      <td>✓</td>
      <td>✓</td>
      <td>✓</td>
      <td>✓</td>
      <td>✓</td>
      <td>✓</td>
      <td>✓</td>
    </tr>
  </tbody>
</table>

### Admin and analytics

Organization-level controls and usage visibility.

<table>
  <thead>
    <tr>
      <th>Feature</th>
      <th>Claude subscription</th>
      <th>Anthropic Console</th>
      <th>Amazon Bedrock</th>
      <th>Claude Platform on AWS</th>
      <th>Google Cloud (Anthropic managed)</th>
      <th>Google Cloud (Google managed)</th>
      <th>Microsoft Foundry</th>
    </tr>
  </thead>

  <tbody>
    <tr>
      <td>[Analytics dashboard and API](/docs/en/analytics)</td>
      <td>✓ (dashboard: Team and Enterprise; API: Enterprise)</td>
      <td>✓ <sup>[4](#fn4)</sup></td>
      <td>✗</td>
      <td>✗</td>
      <td>✗</td>
      <td>✗</td>
      <td>✗</td>
    </tr>

    <tr>
      <td>[Server-managed settings](/docs/en/server-managed-settings)</td>
      <td>✓ (Team and Enterprise)</td>
      <td>See [Platform availability](/docs/en/server-managed-settings#platform-availability)</td>
      <td>✗</td>
      <td>✗</td>
      <td>✗</td>
      <td>✗</td>
      <td>✗</td>
    </tr>

    <tr>
      <td>[Zero Data Retention](/docs/en/zero-data-retention)</td>
      <td>✓ (qualified Enterprise accounts)</td>
      <td>✓ (qualified accounts)</td>
      <td>See note <sup>[3](#fn3)</sup></td>
      <td>✓ (qualified accounts)</td>
      <td>✓ (on request)</td>
      <td>See note <sup>[3](#fn3)</sup></td>
      <td>See note <sup>[3](#fn3)</sup></td>
    </tr>
  </tbody>
</table>

<sup>1</sup> On Google Cloud (Google managed), web search is available for Opus 4, Sonnet 4, Haiku 4.5, and later models.\
&#xA;<sup>2</sup> On Amazon Bedrock, Google Cloud (Google managed), and Microsoft Foundry, auto mode with Opus 4.6 or Sonnet 4.6 requires Claude Code v2.1.328 or later. With Haiku 5.5, it requires v2.1.293 or later. See [Auto mode on Bedrock, Agent Platform, or Foundry](/docs/en/permission-modes#enable-auto-mode-on-bedrock-agent-platform-or-foundry) for the supported models.\
&#xA;<sup>3</sup> Subject to your agreement with the cloud provider.\
&#xA;<sup>4</sup> Dashboard and API only. [Contribution metrics](/docs/en/analytics#enable-contribution-metrics) requires a claude.ai Team or Enterprise organization.\
&#xA;<sup>5</sup> Requires Claude Code v2.1.224 or later on macOS and Linux, including Linux inside WSL 2. On native Windows, requires Claude Code v2.1.234 or later. With API key authentication, messaging is same-machine only. On Amazon Bedrock, Claude Platform on AWS, Google Cloud (Anthropic managed), Google Cloud (Google managed), and Microsoft Foundry, messaging is same-machine only and requires Claude Code v2.1.248 or later. Claude can find your [cloud sessions](/docs/en/claude-code-on-the-web) and your sessions on other machines only from a session that is connected to [Remote Control](/docs/en/remote-control). To connect, you need a claude.ai sign-in and the other [Remote Control requirements](/docs/en/remote-control#requirements). See [Message sessions on other machines](/docs/en/cross-session-messaging#message-sessions-on-other-machines).

> [!NOTE]
>
> If you authenticate through an [LLM gateway](/docs/en/llm-gateway), feature availability matches the underlying provider the gateway forwards to, except for the features Claude Code itself turns off. Whenever `ANTHROPIC_BASE_URL` points at a host other than `api.anthropic.com`, Claude Code turns off features such as [Remote Control](/docs/en/remote-control#requirements), whatever the gateway forwards. Some features, such as the [Advisor](/docs/en/advisor#requirements), work only if the gateway forwards requests intact.
>
> For how the requests Claude Code sends differ between an Amazon Bedrock- or Agent Platform-format gateway, an `ANTHROPIC_BASE_URL` gateway, and a Claude apps gateway sign-in, see [client behavior by connection method](/docs/en/llm-gateway-protocol#how-the-connection-method-changes-client-behavior).

### Summary by provider

Each tab lists what is unavailable or partially supported on that provider, with alternatives where one exists. See also the [provider-specific differences](#features-available-on-every-provider). On Amazon Bedrock, Google Cloud (Google managed), Microsoft Foundry, and Claude Platform on AWS, error reporting and telemetry to Anthropic are off by default. See [default behaviors by API provider](/docs/en/data-usage#default-behaviors-by-api-provider) for what traffic still reaches Anthropic and how to opt out.

> [tab] Amazon Bedrock
>
> **Not available:** all [features that require a Claude subscription](#features-that-require-a-claude-subscription), plus [web search](/docs/en/tools-reference#websearch-tool-behavior), [fast mode](/docs/en/fast-mode), [Advisor](/docs/en/advisor), [Channels](/docs/en/channels), the [analytics dashboard](/docs/en/analytics), [server-managed settings](/docs/en/server-managed-settings), and the [`/design-sync` and `/import` commands](/docs/en/commands#all-commands).
>
> **Partial support:**
>
> * [Desktop](/docs/en/desktop): only via [Claude Desktop on 3P](https://claude.com/docs/third-party/claude-desktop/overview)
> * [Auto mode](/docs/en/permission-modes#enable-auto-mode-on-bedrock-agent-platform-or-foundry): Opus 4.6 and Sonnet 4.6 require Claude Code v2.1.328 or later, and Haiku 5.5 requires v2.1.293 or later
> * [Cross-session messaging](/docs/en/cross-session-messaging): between your sessions on this machine only <sup>[5](#fn5)</sup>
> * [Zero Data Retention](/docs/en/zero-data-retention): subject to your AWS agreement
>
> **Alternatives:** for scheduling, use [`/loop`](/docs/en/scheduled-tasks) instead of `/schedule`. For cloud sessions, use [GitHub Actions](/docs/en/github-actions) or [GitLab CI/CD](/docs/en/gitlab-ci-cd). For web lookups, use the [WebFetch tool](/docs/en/tools-reference#webfetch-tool-behavior) with a specific URL.

> [tab] Claude Platform on AWS
>
> **Not available:** all [features that require a Claude subscription](#features-that-require-a-claude-subscription), plus [fast mode](/docs/en/fast-mode), [Channels](/docs/en/channels), [GitHub Actions](/docs/en/github-actions), the [analytics dashboard](/docs/en/analytics), [server-managed settings](/docs/en/server-managed-settings), and the [`/design-sync` and `/import` commands](/docs/en/commands#all-commands).
>
> **Available here, not on Amazon Bedrock:** [web search](/docs/en/tools-reference#websearch-tool-behavior), plus the [Advisor](/docs/en/advisor) in Claude Code v2.1.300 or later.
>
> **Partial support:**
>
> * [Desktop](/docs/en/desktop): via [Claude Desktop on 3P](https://claude.com/docs/third-party/claude-desktop/configuration#inferenceprovider). Requires Claude Desktop v19.9903.0 or later
> * [Cross-session messaging](/docs/en/cross-session-messaging): between your sessions on this machine only <sup>[5](#fn5)</sup>
>
> **Alternatives:** for scheduling, use [`/loop`](/docs/en/scheduled-tasks) instead of `/schedule`. For cloud sessions, use [GitLab CI/CD](/docs/en/gitlab-ci-cd).

> [tab] Google Cloud (Anthropic managed)
>
> **Not available:** all [features that require a Claude subscription](#features-that-require-a-claude-subscription), plus [Channels](/docs/en/channels), [GitHub Actions](/docs/en/github-actions), the [analytics dashboard](/docs/en/analytics), [server-managed settings](/docs/en/server-managed-settings), and the [`/design-sync` and `/import` commands](/docs/en/commands#all-commands).
>
> **Available here, not on Google Cloud (Google managed):** the [Advisor](/docs/en/advisor) in Claude Code v2.1.300 or later.
>
> **Partial support:**
>
> * [Desktop](/docs/en/desktop): via [Claude Desktop on 3P](https://claude.com/docs/third-party/claude-desktop/configuration#inferenceprovider). Requires Claude Desktop v19.9903.0 or later
> * [Fast mode](/docs/en/fast-mode#use-fast-mode-on-claude-models-on-google-cloud-anthropic-managed): Opus 5.5 and later, and Fable 5.2
> * [Cross-session messaging](/docs/en/cross-session-messaging): between your sessions on this machine only <sup>[5](#fn5)</sup>
> * [Zero Data Retention](https://platform.claude.com/docs/en/build-with-claude/claude-models-on-google-cloud/anthropic-managed#data-retention): available on request. Contact your Anthropic account representative
>
> **Alternatives:** for scheduling, use [`/loop`](/docs/en/scheduled-tasks) instead of `/schedule`.

> [tab] Google Cloud (Google managed)
>
> If you set `CLAUDE_CODE_USE_VERTEX` to use Claude Code with Google Cloud's Agent Platform, you're on this provider.
>
> **Not available:** all [features that require a Claude subscription](#features-that-require-a-claude-subscription), plus [Advisor](/docs/en/advisor), [Channels](/docs/en/channels), the [analytics dashboard](/docs/en/analytics), [server-managed settings](/docs/en/server-managed-settings), and the [`/design-sync` and `/import` commands](/docs/en/commands#all-commands).
>
> **Partial support:**
>
> * [Desktop](/docs/en/desktop): via [Claude Desktop on 3P](https://claude.com/docs/third-party/claude-desktop/overview)
> * [Web search](/docs/en/tools-reference#websearch-tool-behavior): Opus 4, Sonnet 4, Haiku 4.5, and later models
> * [Fast mode](/docs/en/fast-mode#use-fast-mode-on-agent-platform): Opus 5.6 and Fable 5.2 in the global region and the US and EU multi-regions, or standard speed if Agent Platform refuses fast mode
> * [Auto mode](/docs/en/permission-modes#enable-auto-mode-on-bedrock-agent-platform-or-foundry): Opus 4.6 and Sonnet 4.6 require Claude Code v2.1.328 or later, and Haiku 5.5 requires v2.1.293 or later
> * [Cross-session messaging](/docs/en/cross-session-messaging): between your sessions on this machine only <sup>[5](#fn5)</sup>
> * [Zero Data Retention](/docs/en/zero-data-retention): subject to your Google Cloud agreement
>
> **Alternatives:** for scheduling, use [`/loop`](/docs/en/scheduled-tasks) instead of `/schedule`. For cloud sessions, use [GitHub Actions](/docs/en/github-actions) or [GitLab CI/CD](/docs/en/gitlab-ci-cd).

> [tab] Microsoft Foundry
>
> **Not available:** all [features that require a Claude subscription](#features-that-require-a-claude-subscription), plus [fast mode](/docs/en/fast-mode), [Advisor](/docs/en/advisor), [Channels](/docs/en/channels), the [analytics dashboard](/docs/en/analytics), [server-managed settings](/docs/en/server-managed-settings), and the [`/design-sync` and `/import` commands](/docs/en/commands#all-commands).
>
> **Partial support:**
>
> * [Desktop](/docs/en/desktop): only via [Claude Desktop on 3P](https://claude.com/docs/third-party/claude-desktop/overview)
> * [Auto mode](/docs/en/permission-modes#enable-auto-mode-on-bedrock-agent-platform-or-foundry): Opus 4.6 and Sonnet 4.6 require Claude Code v2.1.328 or later, and Haiku 5.5 requires v2.1.293 or later
> * [Cross-session messaging](/docs/en/cross-session-messaging): between your sessions on this machine only <sup>[5](#fn5)</sup>
> * [Zero Data Retention](/docs/en/zero-data-retention): subject to your Azure agreement
>
> **Alternatives:** for scheduling, use [`/loop`](/docs/en/scheduled-tasks) instead of `/schedule`. For cloud sessions, use [GitHub Actions](/docs/en/github-actions) or [GitLab CI/CD](/docs/en/gitlab-ci-cd).

> [tab] Anthropic Console
>
> **Not available:** all [features that require a Claude subscription](#features-that-require-a-claude-subscription).
>
> Everything in [CLI capabilities that vary by provider](#cli-capabilities-that-vary-by-provider) is available, except that [fast mode](/docs/en/fast-mode) with Claude Opus 5 requires [provisioned access](/docs/en/fast-mode#enable-fast-mode-for-your-organization). [Server-managed settings](/docs/en/server-managed-settings) that you configure in a claude.ai Team or Enterprise organization don't reach a session that authenticates with a Console API key. See [Platform availability](/docs/en/server-managed-settings#platform-availability) for how to cover those sessions.
>
> **Partial support:**
>
> * [Desktop](/docs/en/desktop): via [Claude Desktop on 3P with the Claude API](https://claude.com/docs/third-party/claude-desktop/claude-api)

## Availability by subscription plan

If you authenticate through a cloud provider or an Anthropic Console API key, this section does not apply to you. When you sign in with a claude.ai account, your plan determines which of the features below are available.

In Enterprise organizations with the [HIPAA configuration](/docs/en/hipaa-setup) applied, some features in this table are turned off.

| Feature | Pro | Max | Ultra | Team | Enterprise |
| :- | :- | :- | :- | :- | :- |
| [Cloud sessions](/docs/en/claude-code-on-the-web) | ✓ | ✓ | ✓ | ✓ | ✓ <sup>[6](#fn6)</sup> |
| [Cloud scheduled tasks](/docs/en/routines) | ✓ | ✓ | ✓ | ✓ | ✓ |
| [`/big-bets`](/docs/en/claude-code-on-the-web#big-bets) | ✗ | ✓ | ✓ | [Premium seats](https://support.claude.com/en/articles/9266767-what-is-the-team-plan) | ✗ |
| [Remote Control](/docs/en/remote-control) | ✓ | ✓ | ✓ | Owner-enabled | Owner-enabled |
| Voice calls in [Desktop, claude.ai/code](/docs/en/desktop#talk-to-claude-in-a-voice-call), and [mobile cloud sessions](/docs/en/mobile#start-and-monitor-cloud-sessions) | ✓ | ✓ | ✓ | ✓ | ✗ |
| [Channels](/docs/en/channels) | ✓ | ✓ | ✓ | Admin-enabled | Admin-enabled |
| [Skills from MCP servers](/docs/en/mcp#requirements-for-skills-from-mcp-servers) | ✓ | ✓ | ✓ | Admin-enabled | Admin-enabled |
| [MCP events](/docs/en/mcp#mcp-events) | ✓ | ✓ | ✓ | ✗ | ✗ |
| Computer use ([CLI](/docs/en/computer-use)) | ✓ | ✓ | ✓ | Owner-enabled | Owner-enabled |
| [Code Review](/docs/en/code-review) | ✗ | ✗ | ✗ | ✓ | ✓ |
| [PR Steward](/docs/en/pr-steward) | ✗ | ✗ | ✗ | ✓ | ✓ |
| [Claude Approvals](/docs/en/approvals) | ✗ | ✗ | ✗ | ✓ | ✓ |
| [Artifacts](/docs/en/artifacts) | ✓ | ✓ | ✓ | ✓ | ✓ |
| [Analytics dashboard and contribution metrics](/docs/en/analytics) | ✗ | ✗ | ✗ | ✓ | ✓ |
| [Enterprise Analytics API](/docs/en/analytics#access-data-programmatically) | ✗ | ✗ | ✗ | ✗ | ✓ |
| [Server-managed settings](/docs/en/server-managed-settings) | ✗ | ✗ | ✗ | ✓ | ✓ |
| [SSO](https://support.claude.com/en/articles/9266767-what-is-the-team-plan) | ✗ | ✗ | ✗ | ✓ | ✓ |
| SCIM | ✗ | ✗ | ✗ | ✗ | ✓ |
| [Compliance API](https://platform.claude.com/docs/en/api/compliance) | ✗ | ✗ | ✗ | ✗ | ✓ |
| [Zero Data Retention](/docs/en/zero-data-retention) | ✗ | ✗ | ✗ | ✗ | ✓ <sup>[7](#fn7)</sup> |

<sup>6</sup> On Enterprise, requires [a seat that includes Claude Code](https://support.claude.com/en/articles/11845131-use-claude-code-with-your-team-or-enterprise-plan). See [Use Claude Code in the cloud](/docs/en/claude-code-on-the-web).\
&#xA;<sup>7</sup> Not included in the standard Enterprise plan. Requires separate enablement by Anthropic for qualified accounts. See [Zero Data Retention](/docs/en/zero-data-retention).

For pricing and the full plan comparison, see [Team plans](https://support.claude.com/en/articles/9266767-what-is-the-team-plan) and [Enterprise plans](https://support.claude.com/en/articles/9797531-what-is-the-enterprise-plan).

### Ultra plan

Ultra is the new name for the Max 20x plan, and Max is the new name for Max 5x. To check which plan you're on, see your subscription on claude.ai.

In Claude Code, Max and Ultra have the same features, listed in the Max and Ultra columns of the [availability table](#availability-by-subscription-plan). For usage limits and pricing, see the [Claude pricing page](https://claude.com/pricing).

## Model availability

For which Claude models and context-window sizes are available per provider and region, see [Model configuration](/docs/en/model-config) and the [Models overview](https://platform.claude.com/docs/en/about-claude/models/overview). Vision, PDF input, and extended thinking are model capabilities rather than Claude Code features and work on every provider that offers the model. [Prompt caching](/docs/en/prompt-caching) works the same way on most providers; on Amazon Bedrock, support varies by model.

## Related resources

* [Enterprise deployment overview](/docs/en/third-party-integrations): compare authentication, billing, and regions across providers
* Provider setup guides: [Amazon Bedrock](/docs/en/amazon-bedrock), [Claude Platform on AWS](/docs/en/claude-platform-on-aws), [Claude Models on Google Cloud (Anthropic managed)](/docs/en/claude-models-on-google-cloud-anthropic-managed), [Google Cloud's Agent Platform](/docs/en/google-vertex-ai), [Microsoft Foundry](/docs/en/microsoft-foundry)
* [Platforms and integrations](/docs/en/platforms): where Claude Code runs, including the CLI, Desktop, IDE extensions, web, mobile, and CI/CD