# Run Claude Code through a gateway
Source: https://code.claude.com/docs/en/gateways

Route Claude Code through a self-hosted gateway for centralized credentials, usage tracking, and cost controls. Covers the architecture, Anthropic's Claude apps gateway, and using other gateway products.

A gateway is a proxy your organization runs between Claude Code and a model provider. Developers authenticate to the gateway rather than holding provider credentials, so authentication, usage tracking, budgets, and audit logging happen in one place you control.

Claude Code includes a self-hosted gateway, [Claude apps gateway](/docs/en/claude-apps-gateway), in the `claude` binary. If your organization already runs an [LLM gateway](/docs/en/llm-gateway), Claude Code works with that too.

## How a gateway works

Claude Code sends each model request to the gateway. The gateway authenticates the developer, applies the access and budget rules you configure, and forwards the request to your provider with the organization's credential.

The provider can be Anthropic's API or a [cloud provider](/docs/en/third-party-integrations) such as Amazon Bedrock, Google Cloud's Agent Platform, or Microsoft Foundry. With Claude apps gateway, or another gateway that exposes a single Anthropic-format endpoint, changing provider doesn't require touching developer machines.

![Diagram showing Claude Code routing through a gateway. In a developer machines zone, the Claude Code CLI and VS Code extension send requests to the gateway address with a per-developer credential. In a zone labeled your infrastructure, the gateway handles authentication, usage tracking, budgets, and routing, and forwards requests with your organization's credential. In a model providers zone, a solid arrow leads to the provider you configure, shown as the Anthropic API, and dashed arrows lead to other provider options, illustrated with Amazon Bedrock, Google Cloud, and Microsoft Foundry as examples.](https://mintcdn.com/claude-code/gL7ZNMqlDOLl_1GR/images/llm-gateway-flow.svg?fit=max\&auto=format\&n=gL7ZNMqlDOLl_1GR\&q=85\&s=bb21b971604043e7da29cd572941b204)

Two kinds of credential are involved:

* **Developer credential**: each developer has their own, issued by the gateway or through a [company sign-in](/docs/en/llm-gateway-rollout#set-up-sign-in-with-company-accounts). It authenticates them to the gateway and identifies them in usage tracking
* **Provider credential**: the gateway has it and uses it to call your provider account

## Choose a gateway

Claude Code works with Anthropic's own gateway or with a gateway your organization already runs.

### Claude apps gateway

Claude apps gateway is Anthropic's self-hosted gateway, included in the `claude` binary. It routes to Amazon Bedrock, Claude Platform on AWS, Google Cloud, Microsoft Foundry, or the Anthropic API as the upstream. Developers sign in with your corporate identity provider through `/login`, the gateway enforces model access and [managed settings](/docs/en/managed-settings) by IdP group, and it emits [OpenTelemetry Protocol (OTLP)](/docs/en/monitoring-usage) usage metrics to your own observability stack.

See [Availability and limitations](/docs/en/claude-apps-gateway#availability-and-limitations) for what gateway sessions lose.

> [!NOTE]
>
> Gateway sign-in is a browser SSO step that a developer approves. Point CI pipelines directly at your upstream, such as Amazon Bedrock. See [CI pipelines and remote machines](/docs/en/claude-apps-gateway#ci-pipelines-and-remote-machines).

See [Claude apps gateway](/docs/en/claude-apps-gateway) to deploy it.

### Other gateways

If your organization already runs an LLM gateway or API gateway, you can use it instead. Anthropic doesn't endorse, maintain, or audit other gateway products, and doesn't support routing Claude Code to non-Claude models through any gateway. See [Other LLM gateways](/docs/en/llm-gateway) for the admin rollout checklist, what a gateway must implement, and how to point Claude Code at it.

## Subscriptions and gateways

When developers connect through a gateway with a gateway credential, usage is billed to your organization's provider account at API rates, and their claude.ai subscriptions aren't used or charged.

If you set only `ANTHROPIC_BASE_URL`, with no gateway credential or [company sign-in](/docs/en/llm-gateway-rollout#set-up-sign-in-with-company-accounts), a saved claude.ai login stays the active credential. Requests still route through the gateway, but the subscription's usage limits and billing apply. [Other LLM gateways](/docs/en/llm-gateway#subscriptions-and-gateways) covers that configuration and what the gateway has to forward for it to work.

## Configure separately from the gateway

A gateway routes model API requests. Configure these parts separately from the gateway:

* **Which model answers**: pick the model with the `/model` command or [model environment variables](/docs/en/model-config#setting-your-model). Claude apps gateway can bound the choice with a per-group `availableModels` allowlist.
* **Other network traffic**: Claude Code itself sends version checks and downloads directly to Anthropic, separate from the gateway path. Your network still needs egress to the [required domains](/docs/en/network-config). To reduce that traffic, see [Turn off traffic outside the gateway path](/docs/en/llm-gateway-connect#turn-off-traffic-outside-the-gateway-path).
* **Client telemetry**: Claude Code disables its Anthropic-bound client analytics when a session signs in to a Claude apps gateway. To keep pre-sign-in startup analytics off as well, deliver [`DISABLE_TELEMETRY`](/docs/en/managed-settings#turn-telemetry-off-for-your-organization) in the [client-side managed settings](/docs/en/claude-apps-gateway-config#client-side-managed-settings) on each device.
* **Client telemetry on other gateways**: for the telemetry defaults, see [Default behaviors by API provider](/docs/en/data-usage#default-behaviors-by-api-provider).
* **Telemetry destinations**: where Claude Code sends a gateway session's telemetry depends on how the session signed in, and [What's enforced on developers](/docs/en/claude-apps-gateway#whats-enforced-on-developers) says where each kind of session's exports go.
* **Corporate HTTP proxies**: Claude Code sends its requests, including those to the gateway, through the proxy in `HTTPS_PROXY`. If your network requires a proxy, [configure it](/docs/en/network-config). If the proxy applies to a Claude apps gateway you host, [sign-in](/docs/en/claude-apps-gateway#prerequisites) needs the proxy's hostname to resolve to private addresses, or the gateway host in `NO_PROXY`.

## Next steps

The next page depends on who runs the gateway.

* [Claude apps gateway](/docs/en/claude-apps-gateway) to deploy Anthropic's self-hosted gateway with SSO sign-in and OTLP telemetry
* [Other LLM gateways](/docs/en/llm-gateway) for what a gateway your organization already runs must implement, and how to point Claude Code at it
* [Set up Claude Code for your organization](/docs/en/admin-setup) for the wider rollout decisions a gateway is one part of