# Claude Code on Google Cloud's Agent Platform
Source: https://code.claude.com/docs/en/google-vertex-ai

Learn about configuring Claude Code through Google Cloud's Agent Platform, formerly Vertex AI, including setup, IAM configuration, and troubleshooting.

**Deploying Claude Code across your organization?** Talk to sales about enterprise plans, SSO, and centralized billing.

View plans
Contact sales

This page covers one of the two ways to use Claude through your Google Cloud project: Google Cloud's Agent Platform, formerly Vertex AI, which Google manages.

> [!NOTE]
>
> If you use Claude Models on Google Cloud (Anthropic managed), or you use Agent Platform in the **Code** tab of the Claude Desktop app, you need different setup steps:
>
> * **Claude Models on Google Cloud (Anthropic managed)**: follow [its Claude Code setup page](/docs/en/claude-models-on-google-cloud-anthropic-managed)
> * **Code tab, when your organization installed the Claude Desktop app**: ask your administrator to [configure the app for Agent Platform](https://claude.com/docs/third-party/claude-desktop/vertex)
> * **Code tab, when you install the Claude Desktop app yourself**: follow the [single-machine setup steps](https://claude.com/docs/third-party/claude-desktop/installation#single-machine-setup) and enter the [connection and model values for Agent Platform](https://claude.com/docs/third-party/claude-desktop/vertex#configure-the-app)
>
> To check which of the two Google Cloud offerings you use, see [Which offering are you using?](https://platform.claude.com/docs/en/build-with-claude/claude-models-on-google-cloud/overview#which-offering-are-you-using)

## Prerequisites

Before configuring Claude Code with Google Cloud's Agent Platform, formerly Vertex AI, ensure you have:

* A Google Cloud Platform (GCP) account with billing enabled
* A GCP project with Google Cloud's Agent Platform API enabled
* Access to desired Claude models (for example, Claude Sonnet 4.6)
* Google Cloud SDK (`gcloud`) installed and configured
* Quota allocated in desired GCP region

To sign in with your own Google Cloud's Agent Platform credentials, follow [Sign in with Google Cloud's Agent Platform](#sign-in-with-agent-platform) below. To deploy Claude Code across a team, use the [manual setup](#set-up-manually) steps and [pin your model versions](#5-pin-model-versions) before rolling out.

## Sign in with Agent Platform

If you have Google Cloud credentials and want to start using Claude Code through Google Cloud's Agent Platform, the login wizard walks you through it. You complete the GCP-side prerequisites once per project; the wizard handles the Claude Code side.

**1. Enable Claude models in your GCP project**

[Enable Google Cloud's Agent Platform API](#1-enable-agent-platform-api) for your project, then request access to the Claude models you want in the [Google Cloud's Agent Platform Model Garden](https://console.cloud.google.com/vertex-ai/model-garden). See [IAM configuration](#iam-configuration) for the permissions your account needs.

**2. Start Claude Code and choose Google Cloud's Agent Platform**

Run `claude`. At the login prompt, select **3rd-party platform**, then **Google Vertex AI**, the label the login prompt still uses for Google Cloud's Agent Platform. If you're already signed in, run `/login` to open the same menu.

**3. Follow the wizard prompts**

Choose how you authenticate to Google Cloud: Application Default Credentials from `gcloud`, a service account key file, or credentials already in your environment. The wizard asks for your project and region, verifies which Claude models your project can invoke, and lets you pin them. It saves the result to the `env` block of your [user settings file](/docs/en/settings), so you don't need to export environment variables yourself.

After you've signed in, run `/setup-vertex` any time to reopen the wizard and change your credentials, project, region, or model pins. The model pin step starts from your currently pinned models. The wizard writes to `~/.claude/settings.json`, or to `$CLAUDE_CONFIG_DIR/settings.json` when [`CLAUDE_CONFIG_DIR`](/docs/en/env-vars#variables) is set.

## Region configuration

Claude Code supports Google Cloud's Agent Platform [global](https://cloud.google.com/blog/products/ai-machine-learning/global-endpoint-for-claude-models-generally-available-on-vertex-ai), multi-region, and regional endpoints. Set `CLOUD_ML_REGION` to `global`, a multi-region location such as `eu` or `us`, or a specific region such as `us-east5`. Claude Code selects the correct Google Cloud's Agent Platform hostname for each form, including the `aiplatform.eu.rep.googleapis.com` and `aiplatform.us.rep.googleapis.com` hosts for multi-region locations.

> [!NOTE]
>
> Model availability varies across [specific regions](https://cloud.google.com/vertex-ai/generative-ai/docs/learn/locations#genai-partner-models), multi-region locations, and [global endpoints](https://cloud.google.com/vertex-ai/generative-ai/docs/partner-models/use-partner-models#supported_models). You may need to switch to a supported location or specify a supported model.

## Set up manually

To configure Google Cloud's Agent Platform through environment variables instead of the wizard, for example in CI or a scripted enterprise rollout, follow the steps below.

### 1. Enable Agent Platform API

Enable Google Cloud's Agent Platform API in your GCP project. Replace `YOUR-PROJECT-ID` with your GCP project ID here and in the configuration step below:

```bash theme={null}
# Set your project ID
gcloud config set project YOUR-PROJECT-ID

# Enable Agent Platform API
gcloud services enable aiplatform.googleapis.com
```

### 2. Request model access

Request access to Claude models in Google Cloud's Agent Platform:

1. Go to the [Google Cloud's Agent Platform Model Garden](https://console.cloud.google.com/vertex-ai/model-garden)
2. Search for "Claude" models
3. Request access to desired Claude models (for example, Claude Sonnet 4.6)
4. Wait for approval (may take 24-48 hours)

#### Data sharing on Agent Platform

Claude Opus 5.6, the default Opus model, is a [Covered Model](https://platform.claude.com/docs/en/manage-claude/api-and-data-retention#model-specific-data-retention-requirements). Unless Anthropic or Google has confirmed that your project can use it with zero data retention, you must share its prompts and responses with Anthropic. Shared prompts and responses are retained for at least 30 days.

If your project isn't confirmed, Agent Platform rejects requests to this model until you turn on data sharing, with a 403 error that says it `requires data sharing`.

You can resolve the error in the following ways:

* **Switch to Claude Opus 5.5**: if you need zero data retention, follow the steps in [Confirm zero data retention for Opus 5.5](#confirm-zero-data-retention-for-opus-5-5).
* **Turn on data sharing**: open the Claude Opus 5.6 page from [Anthropic's Claude on Google Cloud models](https://docs.cloud.google.com/gemini/platform/models/partner-models/claude) and follow its data sharing step for each location you use.

#### Confirm zero data retention for Opus 5.5

Requests to Claude Opus 5.5 can be stored while data sharing or the **Enable advanced AI capabilities** setting is on for that model in your project. Follow these steps in order:

1. If your project has [Cyber Verification Program](https://platform.claude.com/docs/en/manage-claude/enterprise-frontier-safeguards/cyber-verification-program#agent-platform) access, ask your account team before you change either setting.
2. [Turn off both settings](https://platform.claude.com/docs/en/manage-claude/enterprise-frontier-safeguards/platforms-claude-on-google-cloud#turn-off-retention-and-sharing) in every location you use, for Opus 5.5 and any other model your sessions use, such as [auto mode's classifier model](/docs/en/permission-modes#default-classifier-model).
3. Ask your Anthropic account team to confirm that zero data retention is in effect in your project for Opus 5.5 and any other model your sessions use.
4. After they confirm it, [set your model](/docs/en/model-config#setting-your-model) to `claude-opus-5-5`. Keep it there until your account team confirms that your project can use Claude Opus 5.6 with zero data retention.

### 3. Configure GCP credentials

Claude Code uses standard [Google Cloud authentication](https://cloud.google.com/docs/authentication).

Claude Code supports [X.509 certificate-based Workload Identity Federation](https://cloud.google.com/iam/docs/workload-identity-federation-with-x509-certificates) through the same Application Default Credentials chain. Set `GOOGLE_APPLICATION_CREDENTIALS` to the path of your credential configuration file.

> [!NOTE]
>
> Claude Code addresses Google Cloud's Agent Platform requests to the project in `ANTHROPIC_VERTEX_PROJECT_ID`, even when `GCLOUD_PROJECT`, `GOOGLE_CLOUD_PROJECT`, or the credential file referenced by `GOOGLE_APPLICATION_CREDENTIALS` carries a different project.

#### Advanced credential configuration

Claude Code supports automatic credential refresh for GCP through the `gcpAuthRefresh` setting. Add it to your Claude Code [settings file](/docs/en/settings), for example `~/.claude/settings.json`. When Claude Code detects that your GCP credentials are expired or cannot be loaded, it runs the configured command to obtain new credentials before retrying the request.

```json theme={null}
{
  "gcpAuthRefresh": "gcloud auth application-default login",
  "env": {
    "ANTHROPIC_VERTEX_PROJECT_ID": "your-project-id"
  }
}
```

Before running the command, Claude Code requests an access token with your current credentials to confirm they're actually expired, and skips the command when they still work.

If the check doesn't finish within five seconds, Claude Code also skips the command and runs it only after a request fails with a credential error.

Claude Code shows you the command's output, but can't send the command interactive input. This works well for browser-based authentication flows where the CLI shows a URL and you complete authentication in the browser. The refresh command times out after three minutes if authentication does not complete. If you set `gcpAuthRefresh` in project settings such as `.claude/settings.json`, Claude Code runs it under the same [workspace trust rule as hooks in settings files](/docs/en/permissions#what-runs-before-you-trust-a-folder), which includes `-p` sessions in folders you've never trusted.

### 4. Configure Claude Code

Set the following environment variables:

> [tab] Bash or Zsh
>
> ```bash theme={null}
> # Enable Agent Platform integration
> export CLAUDE_CODE_USE_VERTEX=1
> export CLOUD_ML_REGION=global
> export ANTHROPIC_VERTEX_PROJECT_ID=YOUR-PROJECT-ID
>
> # Optional: Override the Agent Platform endpoint URL for custom endpoints or gateways
> # export ANTHROPIC_VERTEX_BASE_URL=https://aiplatform.googleapis.com/v1
>
> # When CLOUD_ML_REGION=global, override region for models that don't support global endpoints
> # export VERTEX_REGION_CLAUDE_HAIKU_4_5=us-east5
> # export VERTEX_REGION_CLAUDE_4_6_SONNET=europe-west1
> ```

> [tab] PowerShell
>
> ```powershell theme={null}
> # Enable Agent Platform integration
> $env:CLAUDE_CODE_USE_VERTEX = "1"
> $env:CLOUD_ML_REGION = "global"
> $env:ANTHROPIC_VERTEX_PROJECT_ID = "YOUR-PROJECT-ID"
>
> # Optional: Override the Agent Platform endpoint URL for custom endpoints or gateways
> # $env:ANTHROPIC_VERTEX_BASE_URL = "https://aiplatform.googleapis.com/v1"
>
> # When CLOUD_ML_REGION=global, override region for models that don't support global endpoints
> # $env:VERTEX_REGION_CLAUDE_HAIKU_4_5 = "us-east5"
> # $env:VERTEX_REGION_CLAUDE_4_6_SONNET = "europe-west1"
> ```

Most model versions have a corresponding `VERTEX_REGION_CLAUDE_*` variable, listed in the [environment variables reference](/docs/en/env-vars#variables). Check [Google Cloud's Agent Platform Model Garden](https://console.cloud.google.com/vertex-ai/model-garden) to determine which models support global endpoints versus regional only.

If a region value isn't shaped like a region or location name, such as a value with a slash, dot, or space, Claude Code treats it as unset. Each variable then falls back to a different source:

* `VERTEX_REGION_CLAUDE_*`: falls back to the variable that its [reference row](/docs/en/env-vars#variables) names, if any, then to `CLOUD_ML_REGION`
* `CLOUD_ML_REGION`: falls back to `us-east5`

[Prompt caching](/docs/en/prompt-caching) is enabled automatically. To disable it, set `DISABLE_PROMPT_CACHING=1`. To request a 1-hour cache TTL instead of the 5-minute default, set `ENABLE_PROMPT_CACHING_1H=1`; cache writes with a 1-hour TTL are billed at a higher rate. To set different TTLs for your main conversation and for the requests Claude Code makes outside it, [choose the TTL yourself](/docs/en/prompt-caching#choose-the-ttl-yourself).

To raise your rate limits, contact Google Cloud support. When using Google Cloud's Agent Platform, the `/logout` command is unavailable since authentication is handled through Google Cloud credentials.

Claude Code decides between [MCP tool search](/docs/en/mcp#scale-with-mcp-tool-search) and upfront loading by model generation:

* **Claude Opus 4.5, Sonnet 4.5, Haiku 4.5, and later**: Claude Code enables tool search by default.
* **Earlier models**: Claude Code loads MCP tool definitions upfront, because their Agent Platform serving stacks reject the required beta header. Setting `ENABLE_TOOL_SEARCH=true` doesn't override this.

### 5. Pin model versions

> [!WARNING]
>
> Pin specific model versions when deploying to multiple users. Without pinning, model aliases such as `sonnet` and `opus` resolve to Claude Code's built-in default for Google Cloud's Agent Platform, which can lag the newest release and may not yet be enabled in your project. Claude Code [falls back](#startup-model-checks) to an earlier or lower-tier model at startup when the default is unavailable, but pinning lets you control when your users move to a new model.

To pin a model version, set the `ANTHROPIC_DEFAULT_*_MODEL` environment variables to specific Agent Platform model IDs.

For each alias's default version on Google Cloud's Agent Platform, see [Model aliases](/docs/en/model-config#model-aliases). To use Haiku 5.5, run `claude --model claude-haiku-5-5` from your shell on v2.1.293 or later.

This example pins each alias to a specific version:

> [tab] Bash or Zsh
>
> ```bash theme={null}
> export ANTHROPIC_DEFAULT_OPUS_MODEL='claude-opus-4-8'
> export ANTHROPIC_DEFAULT_SONNET_MODEL='claude-sonnet-5'
> export ANTHROPIC_DEFAULT_HAIKU_MODEL='claude-haiku-4-5@20251001'
> ```

> [tab] PowerShell
>
> ```powershell theme={null}
> $env:ANTHROPIC_DEFAULT_OPUS_MODEL = "claude-opus-4-8"
> $env:ANTHROPIC_DEFAULT_SONNET_MODEL = "claude-sonnet-5"
> $env:ANTHROPIC_DEFAULT_HAIKU_MODEL = "claude-haiku-4-5@20251001"
> ```

For current and legacy model IDs, see [Models overview](https://platform.claude.com/docs/en/about-claude/models/overview). See [Model configuration](/docs/en/model-config#pin-models-for-third-party-deployments) for the full list of environment variables.

After you pin, you can also [hide older versions from the `/model` picker](/docs/en/model-config#model-picker-with-a-pinned-model).

Claude Code uses these default models when no pinning variables are set:

| Model type | Default value |
| :- | :- |
| Primary model | `claude-opus-5-6` |
| Small/fast model | `claude-sonnet-5-6` |

Before v2.1.332, the `sonnet` alias and the small/fast model on Google Cloud's Agent Platform were Sonnet 4.5.

Background tasks such as session title generation use the small/fast model, normally a Haiku-class model. On Google Cloud's Agent Platform, Claude Code uses the default Sonnet model for background tasks because Haiku may not be enabled in every project or region. Two selections change which model carries them:

* When you select a primary model with `--model`, `ANTHROPIC_MODEL`, or the `model` setting, background tasks use that model. When Claude Code starts the session on the model you set with [`ANTHROPIC_DEFAULT_MODEL`](/docs/en/model-config#set-a-default-model-for-new-sessions), background tasks use that model too. Setting `ANTHROPIC_DEFAULT_OPUS_MODEL` without `ANTHROPIC_DEFAULT_SONNET_MODEL` also counts as a selection, because the built-in Sonnet model may not be enabled in a project that steers its own Opus.
* To use Haiku for background tasks, set `ANTHROPIC_DEFAULT_HAIKU_MODEL` to a model ID that is available in your project.

> [!WARNING]
>
> Opus models have a higher per-token price than Sonnet models, so if you don't pin a primary model, you're billed at the Opus rate. To use Sonnet 5 as the primary model, set `ANTHROPIC_MODEL` to its full model ID. A deployment that steers the default with `ANTHROPIC_DEFAULT_SONNET_MODEL` and doesn't set `ANTHROPIC_DEFAULT_OPUS_MODEL` keeps its steered Sonnet model as the default, unless [`enforceAvailableModels`](/docs/en/model-config#enforce-the-allowlist-for-the-default-model) is on.

To customize models further:

> [tab] Bash or Zsh
>
> ```bash theme={null}
> export ANTHROPIC_MODEL='claude-opus-4-8'
> export ANTHROPIC_DEFAULT_HAIKU_MODEL='claude-haiku-4-5@20251001'
> ```

> [tab] PowerShell
>
> ```powershell theme={null}
> $env:ANTHROPIC_MODEL = "claude-opus-4-8"
> $env:ANTHROPIC_DEFAULT_HAIKU_MODEL = "claude-haiku-4-5@20251001"
> ```

### 6. Verify your configuration

Start Claude Code and run `/status` to confirm the setup. The `API provider` line shows `Google Vertex AI`, and the `GCP project`, `Default region`, and `Model` lines show your project ID, region, and resolved model. If the provider line is missing, the environment variables aren't reaching the process. Confirm they are exported in the shell where you launched `claude`, or set them in the `env` block of your [settings file](/docs/en/settings).

## Startup model checks

At startup, Claude Code checks that your project can use the models it plans to run. The result depends on whether you [pinned a model version](#5-pin-model-versions):

* **You pinned an older model version**: if your project can invoke the newer version, Claude Code prompts you to update the pin. If you accept, Claude Code writes the new model ID to your [user settings file](/docs/en/settings) and restarts.
* **You didn't pin, and the default model isn't available**: Claude Code shows a notice and uses an earlier model version for that session, or a Sonnet model if no Opus version is available. To stop the notice, enable the model that it names or pin a version of that model.
* **You didn't pin, and you have no quota for the default model**: requests can fail until you raise the quota or [pin a model version](#5-pin-model-versions).

Claude Code doesn't prompt you to update these pins:

* A pin in the `env` block of [managed settings](/docs/en/managed-settings)
* On v2.1.354 or later, a pin in the `env` block of project settings, local settings, or settings that you pass with `--settings`
* On v2.1.354 or later, a pin whose [`VERTEX_REGION_CLAUDE_*` variable](#4-configure-claude-code) names a region other than `global`, your default region, or the newer version's region

### Start a session on a specific model

If you [start a session](/docs/en/model-config#setting-your-model) on a specific Sonnet or Opus version, such as with `--model`, Claude Code pins the matching alias to that version for the session. It also skips the startup check for the default that your model replaces. An alias that you already pinned keeps its version.

When you start a session on a model alias such as `opus` or on a model ID Claude Code doesn't recognize, that value doesn't act as a pin.

### Remembered model refusals

When the startup model checks find a model your project can't invoke, Claude Code can remember the refusal on this machine for up to a day. If your administrator re-enables a current default model, start Claude Code at least ten minutes after the last check to use the model again. To stop Claude Code from remembering refusals, set [`CLAUDE_CODE_SKIP_MODEL_ACCESS_MEMORY=1`](/docs/en/env-vars).

### When your organization enforces a model allowlist

To limit the startup model checks and their [fallback](#startup-model-checks) to models your `availableModels` list permits, set [`enforceAvailableModels`](/docs/en/model-config#enforce-the-allowlist-for-the-default-model) in managed settings. This requires Claude Code v2.1.287 or later.

The checks compare each entry with the model ID they would send to Agent Platform, so write the list in those IDs.

This example permits Opus 4.8 and Sonnet 4.6:

```json theme={null}
{
  "availableModels": ["claude-opus-4-8", "claude-sonnet-4-6"],
  "enforceAvailableModels": true
}
```

For aliases, version prefixes, and `modelOverrides` entries, see [Pin models for third-party deployments](/docs/en/model-config#pin-models-for-third-party-deployments).

### When a model is disabled mid-session

When Agent Platform rejects your session's model as unavailable in your project or region, Claude Code switches your session to another model, and you can keep working. You see a message that starts with `Switched to <fallback> because <model> is not available`. This happens, for example, when an administrator disables the model in [Model Garden](https://console.cloud.google.com/vertex-ai/model-garden) or it isn't served in your region.

If you configured a [fallback model chain](/docs/en/model-config#fallback-model-chains), Claude Code switches to your configured fallback instead. Without a chain, the request fails in cases such as these:

* Your session is on a [pinned model](#5-pin-model-versions)
* Your session is still on the [specific Sonnet or Opus version you started it on](#start-a-session-on-a-specific-model), such as with the `--model` flag
* In this session, you last set `/model` to a specific [non-default](#5-pin-model-versions) Sonnet or Opus version, such as Opus 4.8
* None of the [models Claude Code tries](#startup-model-checks) is available. In [auto mode](/docs/en/permission-modes#enable-auto-mode-on-bedrock-agent-platform-or-foundry), Claude Code only switches to a model auto mode supports on Agent Platform.

If the request fails because the model is unavailable, run [`/model`](/docs/en/model-config#setting-your-model), highlight a model available in your project and region, and press `s` to switch this session.

To have rejected requests fail instead of switching, set [`CLAUDE_CODE_DISABLE_MODEL_ACCESS_FALLBACK=1`](/docs/en/env-vars). If you configured a fallback model chain, remove it as well, because Claude Code still moves to that fallback.

## IAM configuration

Assign the `roles/aiplatform.user` role, which includes the required permissions:

* `aiplatform.endpoints.predict` - Required for model invocation and token counting

For more restrictive permissions, create a custom role with only the permissions above.

For details, see [Google Cloud's Agent Platform IAM documentation](https://cloud.google.com/vertex-ai/docs/general/access-control).

## 1M token context window

These models run with the [1M token context window](https://platform.claude.com/docs/en/build-with-claude/context-windows#context-window-sizes-by-model) by default on Google Cloud's Agent Platform, with no `[1m]` suffix needed:

* Fable models
* Sonnet 5 and later
* Haiku 5.5
* Opus 4.7 and later

To keep a 200K window instead, set [`CLAUDE_CODE_DISABLE_1M_CONTEXT=1`](/docs/en/model-config#turn-off-1m-context).

Opus 4.6 and Sonnet 4.6 reach the 1M window when you select their `[1m]` variant. The [setup wizard](#sign-in-with-agent-platform) offers a 1M context option when it pins either model. To enable it for a manually pinned model instead, append `[1m]` to the model ID. See [Pin models for third-party deployments](/docs/en/model-config#pin-models-for-third-party-deployments) for details, including how to use the 1M window without changing the pin.

Before v2.1.287, the Fable models and Opus 4.7 and later ran with a 200K window by default on Google Cloud's Agent Platform and reached the 1M window through a `[1m]` suffix.

## Troubleshooting

If you encounter "Could not load the default credentials" errors:

* Run `gcloud auth application-default login` to set up Application Default Credentials
* Set `GOOGLE_APPLICATION_CREDENTIALS` to a service account key file path
* See [Configure GCP credentials](#3-configure-gcp-credentials) for all options

If you encounter quota issues:

* Check current quotas or request quota increase through [Cloud Console](https://cloud.google.com/docs/quotas/view-manage)

If you encounter "model not found" 404 errors:

* Confirm model is Enabled in [Model Garden](https://console.cloud.google.com/vertex-ai/model-garden)
* Verify the model is available in the location you specified. Some models are offered only on `global` or multi-region locations such as `eu` and `us`, not in specific regions
* If using `CLOUD_ML_REGION=global`, check that your models support global endpoints in [Model Garden](https://console.cloud.google.com/vertex-ai/model-garden) under "Supported features". For models that don't support global endpoints, either:
  * Specify a supported model via `ANTHROPIC_MODEL` or `ANTHROPIC_DEFAULT_HAIKU_MODEL`, or
  * Set a region or multi-region location using the model's `VERTEX_REGION_CLAUDE_*` variable, listed in the [environment variables reference](/docs/en/env-vars#variables)

If you encounter 429 errors:

* For regional endpoints, ensure the primary model and small/fast model are supported in your selected region
* Consider switching to `CLOUD_ML_REGION=global` for better availability

## Additional resources

* [Google Cloud's Agent Platform documentation](https://cloud.google.com/vertex-ai/docs)
* [Google Cloud's Agent Platform pricing](https://cloud.google.com/vertex-ai/pricing)
* [Google Cloud's Agent Platform quotas and limits](https://cloud.google.com/vertex-ai/docs/quotas)