# Set up Claude Code for a HIPAA-ready organization
Source: https://code.claude.com/docs/en/hipaa-setup

Prepare computers and organization settings to run Claude Code under the unified HIPAA configuration, with cloud sessions, scheduled tasks, and Remote Control.

The unified HIPAA configuration is an organization setting on Claude Enterprise plans, for organizations that handle protected health information (PHI) and have a Business Associate Agreement (BAA) with Anthropic. It includes chat, Claude Code (local mode), Cowork (local mode), unified Claude, Claude Code cloud sessions, scheduled tasks that run in the cloud, and Remote Control. It also restricts features in these products.

Applying the unified HIPAA configuration doesn't turn on cloud sessions, cloud scheduled tasks, or Remote Control. Your BAA covers cloud sessions, cloud scheduled tasks, and Remote Control only after the unified HIPAA configuration is applied and an Owner has the feature turned on.

Instead of the unified configuration, your organization might have one of these:

* **[The earlier HIPAA configuration](https://support.claude.com/en/articles/17318731#h_0661d987dc)** for Claude Code (local mode) and Cowork (local mode): cloud sessions, cloud scheduled tasks, and Remote Control aren't available under it
* **[HIPAA enabled for chat only](https://support.claude.com/en/articles/17318731#h_8fa7e371d8)**: no HIPAA configuration is applied to Claude Code or Cowork. See [Healthcare compliance (BAA)](/docs/en/legal-and-compliance#healthcare-compliance-baa) for when your BAA extends to Claude Code.

To find out whether the unified one is applied, see [Check which configuration is applied](#check-which-configuration-is-applied). On this page, "the HIPAA configuration" means the unified one or the earlier one.

> [!NOTE]
>
> "(local mode)" means a local session, not a [cloud session](/docs/en/claude-code-on-the-web). Local sessions run in one of these places:
>
> * Claude Code in the terminal
> * Claude Code in the Code tab of Claude Desktop
> * Cowork in Claude Desktop
>
> The Claude Code extensions for VS Code and JetBrains aren't part of (local mode). They keep working with the HIPAA configuration applied, but your BAA doesn't cover them. See the [Implementation Guide](https://trust.anthropic.com/resources?s=l1wrssd9hsbi4gak0tp5a6\&name=%5Banthropic%5D-hipaa-ready-offering-implementation-guide) for the full list of Eligible Services.

This page is for the IT or security administrator who prepares developers' computers, and for the Owner who turns on cloud features. The Primary Owner of your Claude organization applies the configuration itself. [Unified Claude Coverage for HIPAA customers](https://support.claude.com/en/articles/17318731) explains what your BAA includes, which settings turn off, and how to apply the configuration.

If members of your organization also use Cowork, follow [Set up Cowork (local mode) for a HIPAA-ready organization](https://claude.com/docs/cowork/hipaa-setup) as well.

The table shows when to do each part of the setup:

| When | What to do |
| :- | :- |
| Before the configuration is applied | [Prepare computers](#prepare-computers-before-the-hipaa-configuration-is-applied), starting with a [backup of local work](#back-up-local-work). Read [what applying the unified configuration changes](#what-applying-the-unified-configuration-changes) |
| After it's applied | [Confirm the configuration on a computer](#confirm-the-configuration-on-a-computer), then [check which cloud features stayed on](#what-applying-the-unified-configuration-changes) |
| At least 1 hour after it's applied | [Turn on cloud sessions and Remote Control](#turn-on-cloud-sessions-and-remote-control), if your organization plans to use them |
| Ongoing | [Manage local session data](#manage-local-session-data). Before you give a member access to Claude Code, [have them back up local work](#back-up-local-work) |

## Prepare computers before the HIPAA configuration is applied

We recommend you start with the tasks in this section and complete them before the configuration is applied.

### Back up local work

Ask developers to back up [local work](#manage-local-session-data) before you [deploy managed settings](#deploy-managed-settings). After the configuration is applied, their computers can permanently delete work that has been idle for 30 days, or for the cleanup period you or the developer set. That covers Code tab sessions, Cowork (local mode) tasks, and Claude Code transcripts and prompt history. This can start within minutes of the app next opening.

If your organization already has the earlier (local mode) configuration, moving to the unified one doesn't delete local work. The cleanup that already runs on developers' computers continues.

> [!WARNING]
>
> With the HIPAA configuration applied, ask members to back up local work before you give them access to Claude Code. That includes moving them from a **Chat** seat to a **Chat + Claude Code** seat. Afterwards, their computers can permanently delete work that has been idle for 30 days, or for the cleanup period that's set.

### Check how developers sign in and connect

The HIPAA configuration takes effect only in sessions where a developer signs in with a Claude Enterprise account and Claude Code connects directly to the Claude API. On any other connection, developers can keep using Claude Code, but it doesn't apply the [HIPAA configuration](#what-developers-see-in-claude-code).

The table shows which connections are eligible. To find out whether your BAA covers a session in a "No" row, see [Unified Claude Coverage for HIPAA customers](https://support.claude.com/en/articles/17318731).

| How Claude Code connects | Eligible for the HIPAA configuration |
| :- | :- |
| A Claude Enterprise account, connecting directly to the Claude API | Yes |
| Amazon Bedrock, Google Cloud's Agent Platform, Microsoft Foundry, Claude Platform on AWS, or a [Claude apps gateway](/docs/en/claude-apps-gateway) | No |
| An [LLM gateway](/docs/en/llm-gateway) or any other custom `ANTHROPIC_BASE_URL` | No |
| `ANTHROPIC_AUTH_TOKEN` or `apiKeyHelper`, on a computer with no Claude Enterprise sign-in | No |
| A Claude Console API key or [federation credentials](/docs/en/authentication#anthropic-profiles-and-federation-credentials) | No. These sessions belong to a Claude Console organization, which has its own agreement and settings |

#### Check how a computer connects

Open a terminal on the computer, run `claude`, and enter `/status` at the prompt. The **Status** tab shows these lines:

| Line | When it appears |
| :- | :- |
| `Login method` and `Organization` | The session is signed in with a claude.ai account. For a Claude Enterprise account, `Login method` reads `Claude Enterprise account` and `Organization` shows your organization |
| `API provider` | Only when the session uses a cloud provider or a Claude apps gateway |
| `Anthropic base URL` | Only when `ANTHROPIC_BASE_URL` is set |

If a computer uses a connection that isn't eligible for the HIPAA configuration, you can use [managed settings](#deploy-managed-settings) to block cloud providers, gateways, and credentials set with `ANTHROPIC_API_KEY`, `ANTHROPIC_AUTH_TOKEN`, or `apiKeyHelper`.

### Update Claude Code and Claude Desktop

The HIPAA configuration requires Claude Code v2.1.285 or later and Claude Desktop v2.19675.0 or later. If your organization uses both the terminal and the [Claude Desktop app](/docs/en/desktop), update both.

To read the installed Claude Code version, run this command in a terminal. It's the same in Bash, Zsh, and PowerShell:

```bash theme={null}
claude --version
```

A supported installation prints `2.1.285 (Claude Code)` or a higher number.

To read the installed Claude Desktop version, see [Check your version](/docs/en/desktop#check-your-version).

#### What developers see on an older version

For organizations with the HIPAA configuration, Anthropic's servers reject requests from versions older than the minimum version. Anthropic raises the minimum version over time.

| App | What a developer sees on an older version |
| :- | :- |
| Claude Code | Each request fails with an [`API Error`](/docs/en/errors#claude-code-does-not-support-this-model) that names the minimum version and the version the developer is on |
| Claude Desktop | An **Update required** dialog that tells the developer to update Claude Desktop to continue using the **Code** tab |

To keep developers on a supported version, [keep Claude Code updated](/docs/en/setup#update-claude-code). For Claude Desktop, see [Update Claude Desktop](https://claude.com/docs/cowork/hipaa-setup#update-claude-desktop).

### Allow network access

Allow the hosts in this table through your proxy and firewall, over HTTPS on port 443. Allow each whole host, not individual paths. Browser sign-in can need more hosts than the table lists.

| Host | Needed for |
| :- | :- |
| `api.anthropic.com` | Claude API requests, telemetry, and the organization policy that tells Claude Code the HIPAA configuration is on |
| `claude.ai`, `claude.com`, `platform.claude.com` | Sign-in and token refresh |
| `sso.claude.com`, `api.workos.com` | Browser sign-in, when your organization uses single sign-on |
| `auth.workos.com` | Browser sign-in, when your identity provider's single sign-on settings use this host |
| `assets-proxy.anthropic.com`, `hcaptcha.com`, `*.hcaptcha.com`, `captcha.claudeusercontent.com`, `challenges.cloudflare.com` | Browser sign-in |
| `downloads.claude.ai` | The native installer and its updates |
| `mcp-proxy.anthropic.com` | [Connectors from claude.ai](/docs/en/mcp#use-mcp-servers-from-claude-ai) |

These pages cover other hosts and proxy certificates:

* **Other install methods and optional features**: [Network access requirements](/docs/en/network-config#network-access-requirements) lists the hosts that npm and Homebrew installs check for updates, and the hosts for features such as plugin installs
* **The Code tab and Cowork**: [Desktop network access requirements](/docs/en/desktop#network-access-requirements) lists the additional hosts Claude Desktop needs
* **Proxies that inspect TLS**: [Custom CA certificates](/docs/en/network-config#custom-ca-certificates) shows how to trust your proxy's certificate

Sessions that go through a corporate HTTPS proxy are still eligible for the HIPAA configuration, as long as the proxy can reach the hosts in the table.

### Deploy managed settings

You can use [managed settings](/docs/en/managed-settings) to direct developers to sign in with a Claude Enterprise account, to block cloud providers and gateways, and to set how many days every computer keeps local session data. The settings apply whether or not the HIPAA configuration is in effect.

The settings in this section are a sample that we recommend as a starting point. Your organization is responsible for deciding what its own environment needs and for confirming that its configuration meets those needs.

The following sample sets four keys that you could add to the [managed settings](/docs/en/managed-settings#choose-a-delivery-mechanism) your organization deploys:

```json theme={null}
{
  "forceLoginMethod": "claudeai",
  "forceLoginOrgUUID": "xxxxxxxx-xxxx-xxxx-xxxx-xxxxxxxxxxxx",
  "allowedProviders": ["anthropic"],
  "cleanupPeriodDays": 30
}
```

For a fuller `managed-settings.json` with sandboxing, a network allowlist, credential protections, and local data retention, see `settings-hipaa.json` and `README-hipaa.md` in the [settings examples repository](https://github.com/anthropics/claude-code/tree/main/examples/settings).

If developers will run cloud sessions, have an Owner set their policy in [server-managed settings](/docs/en/server-managed-settings), because managed settings that you deploy to computers don't reach cloud sessions. Include the keys from your managed settings file.

#### What each key does

The table shows what to set each key to and what Claude Code enforces for it.

| Key | Set it to | What Claude Code enforces |
| :- | :- | :- |
| [`forceLoginMethod`](/docs/en/settings-reference#forceloginmethod) | `"claudeai"` | Claude Code directs developers to claude.ai sign-in instead of Claude Console |
| [`forceLoginOrgUUID`](/docs/en/settings-reference#forceloginorguuid) | Your organization ID, which an [Owner](/docs/en/server-managed-settings#access-control) can copy from [claude.ai admin settings](https://claude.ai/admin-settings/organization) | Claude Code exits at startup when the claude.ai sign-in belongs to another organization |
| [`allowedProviders`](/docs/en/settings-reference#allowedproviders) | `["anthropic"]` | If you set this key in [endpoint-managed settings](/docs/en/managed-settings#choose-a-delivery-mechanism), Claude Code refuses to start on a cloud provider or a gateway |
| [`cleanupPeriodDays`](/docs/en/settings-reference#cleanupperioddays) | The number of days your records policy lets a computer keep session data | Every computer deletes old session data after the same number of days |

> [!WARNING]
>
> Check the `forceLoginOrgUUID` value before you deploy it. If it doesn't match your organization ID, Claude Code exits at startup for every developer who signs in with a claude.ai account.

The HIPAA configuration doesn't limit `cleanupPeriodDays`, so a developer can raise it in their own settings. When you set it in managed settings, Claude Code ignores the developer's value.

With `forceLoginMethod` or `forceLoginOrgUUID` set, Claude Code also refuses sessions that authenticate with `ANTHROPIC_API_KEY`, `ANTHROPIC_AUTH_TOKEN`, or `apiKeyHelper`.

#### Confirm the settings loaded

On a computer that has the settings, run `claude`, sign in with a Claude Enterprise account, and enter `/status`. The `Setting sources` line lists `Enterprise managed settings` followed by the source in parentheses, such as `(file)`, and the `Allowed providers` line reads `Anthropic API (managed allowedProviders)`. If `Setting sources` doesn't list it, or the `Allowed providers` line is missing, see [Check that a policy is in force](/docs/en/managed-settings#check-that-a-policy-is-in-force).

#### Sessions the managed settings keys don't block

Even with these keys deployed, some sessions can still run without the HIPAA configuration:

* **Claude Console sign-ins and federation credentials**: [Restrict login to your organization](/docs/en/authentication#restrict-login-to-your-organization) lists what Claude Code checks for each sign-in path and credential.
* **Server-managed settings**: if your organization also uses [server-managed settings](/docs/en/server-managed-settings), have an Owner add the same keys there. [How Claude Code combines managed sources](/docs/en/managed-settings#how-claude-code-combines-managed-sources) explains which source applies.
* **Cloud providers and gateways**: if you set [`allowedProviders`](/docs/en/settings-reference#allowedproviders) only in server-managed settings, a developer can still start Claude Code on a cloud provider or a gateway. To block those sessions, also set it in [endpoint-managed settings](/docs/en/managed-settings#choose-a-delivery-mechanism).
* **Versions older than v2.1.285**: these versions ignore `allowedProviders`, so they can still start on a cloud provider or a gateway. To make v2.1.163 through v2.1.284 refuse to start, you can add [`requiredMinimumVersion`](/docs/en/settings-reference#requiredminimumversion) set to `"2.1.285"` to the same managed settings as the [sample keys](#deploy-managed-settings). Versions before v2.1.163 ignore `requiredMinimumVersion` as well as `allowedProviders`, so [update those computers](#update-claude-code-and-claude-desktop).

To find out whether your BAA covers a session that runs without the HIPAA configuration, see [Unified Claude Coverage for HIPAA customers](https://support.claude.com/en/articles/17318731).

### Restrict Claude Desktop sign-in

If developers use the Code tab of Claude Desktop, also set `forceLoginOrgUUID` in the Claude Desktop policy, as [Restrict sign-in to your organization](/docs/en/desktop#restrict-sign-in-to-your-organization) describes. If you set it only in Claude Code's managed settings, a developer who already uses a Claude API key or Claude Console account in Claude Desktop can keep running Code tab sessions with it.

## Confirm the configuration on a computer

Run this check on one managed computer after the configuration is applied to your organization.

This check confirms local sessions only, and shows the same result under the earlier (local mode) configuration and the unified one. To check whether the unified configuration is applied, see [Check which configuration is applied](#check-which-configuration-is-applied).

**1. Restart Claude Code**

Quit any running session, open a terminal, and run `claude`. A running session that's in use picks up the configuration within about an hour without a restart. When you restart, Claude Code fetches it right away.

**2. Check the startup notice**

Confirm that Claude Code prints `Per your organization's policy, some features are limited · /status for details` when it starts.

**3. Check the footer**

Confirm that a `HIPAA configured` tag appears at the right of the footer, below the prompt. Before v2.1.286, the tag read `HIPAA`.

**4. Run /status**

Enter `/status` at the prompt. Confirm that the **Status** tab lists `HIPAA` on the `Organization configuration` line.

**5. Check Claude Desktop**

Applying the HIPAA configuration can turn the Code tab off for your organization. If developers use the Code tab, ask an Owner to make sure the **Desktop** toggle in [**Organization settings > Claude Code**](https://claude.ai/admin-settings/claude-code) is on. For Cowork, see [Confirm the HIPAA configuration in Claude Desktop](https://claude.com/docs/cowork/hipaa-setup#confirm-the-hipaa-configuration-in-claude-desktop).

Reload Claude Desktop or sign in again. Confirm that the title bar shows a **HIPAA configured** label. On a Mac, open the sidebar to see it.

If `HIPAA` is missing from `/status`, check these causes in order:

1. **The wrong account or connection**: confirm that `/status` shows your organization on the `Organization` line, and shows no `API provider` or `Anthropic base URL` line. [Check how developers sign in and connect](#check-how-developers-sign-in-and-connect) lists which sign-in and connection methods aren't eligible for the configuration.
2. **A blocked policy fetch**: look for an `Organization policy` line in `/status`, which gives the cause. Outside a session, run `claude doctor` and read the same line, which says where Claude Code loaded the policy from or why the policy didn't load. Allow `api.anthropic.com` through your proxy, then restart Claude Code.
3. **The configuration isn't applied yet**: ask the Primary Owner whether they have applied the configuration.

## Cloud sessions and Remote Control under the HIPAA configuration

An Owner can turn on cloud sessions, cloud scheduled tasks, and Remote Control once the unified HIPAA configuration is applied to your organization.

### Check which configuration is applied

To find out whether the unified configuration is applied, have an [Owner](/docs/en/server-managed-settings#access-control) open [**Organization settings > Data and privacy**](https://claude.ai/admin-settings/data-privacy-controls) and look below the **HIPAA configuration** row:

* **A Unified HIPAA configuration row with a check mark and no button**: it's applied.
* **A row whose title ends in HIPAA configuration, with an Apply button**: it isn't applied yet. Only the Primary Owner can apply it, and you can't undo it. If the button is grayed out for the Primary Owner, have them hover over it to see why.
* **A button that says only Apply HIPAA configuration**: the unified configuration isn't applied, and clicking the button doesn't apply it. Contact your Anthropic account team, or [Anthropic Support](https://support.claude.com) if you don't have one.
* **None of these**: ask your account team or Anthropic Support whether it's applied.

### What applying the unified configuration changes

Applying the configuration can turn off cloud sessions, cloud scheduled tasks, and Remote Control. Any that were already on and available to your members can stay on. After you apply, check all three toggles and turn off any that your policies don't allow:

* **Cloud sessions** and **Remote Control**: at [**Organization settings > Claude Code**](https://claude.ai/admin-settings/claude-code)
* **Scheduled tasks**: at [**Organization settings > Capabilities > Automation**](https://claude.ai/admin-settings/capabilities)

Applying the configuration also changes GitHub and network access:

* **GitHub**: the built-in GitHub integration turns off at [**Organization settings > Connectors**](https://claude.ai/admin-settings/connectors), so developers can't connect a github.com account. Cloud sessions and cloud scheduled tasks can still clone and fetch with an account that a developer connected before you applied the configuration. They can also push to non-public repositories in your organization's [linked GitHub accounts](/docs/en/admin-setup#connected-github-accounts) if the [Claude GitHub App](https://github.com/apps/claude) has access to them.
* **Network egress**: network egress turns off unless an Owner accepted its terms and that acceptance is on record. If it stayed on, review the rows under **Allow network egress** at [**Organization settings > Capabilities**](https://claude.ai/admin-settings/capabilities), because sessions in personal environments use them.

Sessions and scheduled runs that started before, or just after, the configuration is applied aren't stopped. They can keep their earlier network access.

> [!WARNING]
>
> If your organization has [Zero Data Retention](/docs/en/zero-data-retention) for Claude Code, applying the unified HIPAA configuration also ends it, and you can't undo this.

### Turn on cloud sessions and Remote Control

Work through the steps in this section in order with an Owner. Turn on only what your policies allow. Wait at least 1 hour after the configuration is applied. While the hour runs, the **Unified HIPAA configuration** row on the **Data and privacy** page shows when it ends.

If your organization has Zero Data Retention for Claude Code, Anthropic turns it off automatically, usually about an hour after you apply. Until then, cloud sessions, cloud scheduled tasks, and Remote Control stay unavailable, and the row shows **Cloud features aren't available yet** instead of an end time. Start the steps once that message is gone. Contact your Anthropic account team if it's still there a day after you apply.

#### Turn on feature toggles

[After the wait](#turn-on-cloud-sessions-and-remote-control), have an Owner go to [**Organization settings > Claude Code**](https://claude.ai/admin-settings/claude-code) and turn on **Cloud sessions**. Then turn on **Remote Control** if you want it, which needs cloud sessions on.

#### Decide on GitHub and network access

Review your own network policy before you decide on GitHub and network access. Both can open an outbound path from cloud sessions, and your BAA doesn't cover data that leaves through them. If you leave GitHub off, sessions can [still use GitHub accounts that developers connected before you applied the configuration](#what-applying-the-unified-configuration-changes). Skip any of the next four steps that you don't need.

**1. Check network egress that stayed on**

If **Allow network egress** stayed on at [**Organization settings > Capabilities**](https://claude.ai/admin-settings/capabilities), turn it off or change rows you no longer want. Sessions in personal environments, and code execution in chat and Cowork, use them.

**2. If you want GitHub, turn it back on**

If developers need to connect a github.com account, turn GitHub back on at [**Organization settings > Connectors**](https://claude.ai/admin-settings/connectors) and accept the notice.

**3. If sessions push, link your GitHub organization**

To let sessions push to a GitHub organization that isn't linked yet, link it at [**Organization settings > Git providers**](https://claude.ai/admin-settings/source-control) while GitHub is turned on under **Connectors**. Whoever makes the link must be an owner of that GitHub organization. The GitHub organization needs the Claude GitHub App installed, with access to each repository that sessions push to.

**4. If sessions need more domains, allow them**

If cloud sessions need a domain, such as a package registry, have an Owner follow [Network access with the unified HIPAA configuration](/docs/en/cloud-environments#network-access-with-the-unified-hipaa-configuration).

#### Add permissions to custom roles

If your organization uses [custom roles](https://support.claude.com/en/articles/13930452), add the permissions at [**Organization settings > Roles**](https://claude.ai/admin-settings/roles), so that members with those roles can use the features. Remote Control needs both the cloud sessions permission and the **Claude Code remote control** permission. Scheduled tasks have their own permission.

#### Decide on scheduled tasks

While the **Scheduled tasks** toggle is on, developers' cloud scheduled tasks run, even with **Cloud sessions** off. Any that came due while the toggle was off runs once, from seconds to about an hour after you turn it on.

Set the **Scheduled tasks** toggle at [**Organization settings > Capabilities > Automation**](https://claude.ai/admin-settings/capabilities):

* **If you want [cloud scheduled tasks](/docs/en/routines)**: turn it on
* **Otherwise**: make sure it's off

If the **Scheduled tasks** toggle is on, ask developers right away to [review their cloud scheduled tasks](/docs/en/routines#edit-and-control-scheduled-tasks), and to pause or delete any they no longer want. Each developer sees only their own tasks, and only while the toggle is on. On the web, the task list also needs **Cloud sessions** on.

#### Update managed settings and restart Claude Code

To allow Remote Control, remove [`disableRemoteControl`](/docs/en/settings-reference#disableremotecontrol) from your managed settings if it's set to `true` there, as it is in the [`settings-hipaa.json` example](https://github.com/anthropics/claude-code/tree/main/examples/settings). If you copied the key into server-managed settings, remove it there too.

When you finish, ask developers to restart Claude Code so it picks up the changes.

### What developers see in cloud sessions

These limits apply even after an Owner turns cloud sessions on:

| What a developer notices | Why |
| :- | :- |
| A push to a github.com repository is refused | The repository is public, or no Claude GitHub App installation that your organization linked under **Git providers** covers it |
| A cloud session can't reach a domain | An Owner sets which domains cloud sessions can reach. [Ask an Owner to allow the domain](/docs/en/cloud-environments#network-access-with-the-unified-hipaa-configuration) by its exact name. Cloud sessions skip wildcard entries and internal names, such as names ending in `.internal` or `.local` |
| `claude --cloud` refuses to upload a local repository | Uploading a local repository is off. To start the session from GitHub, the developer [connects GitHub](/docs/en/web-quickstart#connect-github) if they haven't, which needs an Owner to [turn GitHub on](#decide-on-github-and-network-access). Then have the Claude GitHub App installed on the repository and push the branch |
| `/web-setup` is unavailable | Quick setup is off. Developers connect GitHub in the browser instead |
| The WebFetch tool is unavailable | WebFetch is off in cloud sessions too |
| [`/big-bets`](/docs/en/claude-code-on-the-web#big-bets), [Code Review](/docs/en/code-review), [ultrareview](/docs/en/ultrareview), and [self-hosted environments](/docs/en/self-hosted-environments) are unavailable | No setting turns them on |
| A cloud session can't be shared | Session sharing is off until an Owner turns on **Share cloud sessions** at [**Organization settings > Data and privacy**](https://claude.ai/admin-settings/data-privacy-controls) |

## What developers see in Claude Code

With the HIPAA configuration applied, some Claude Code features are off or behave differently in the terminal. The table lists the changes developers are most likely to ask you about. For the earlier configuration, the [HIPAA feature availability table](https://support.claude.com/en/articles/8114513-business-associate-agreements-baa-for-commercial-customers) lists Claude Code and Cowork features, including the ones an Owner can turn back on. For the unified one, see [Unified Claude Coverage for HIPAA customers](https://support.claude.com/en/articles/17318731).

| What a developer notices | Why |
| :- | :- |
| The WebFetch tool is unavailable | WebFetch is off. Web search still works |
| `--cloud`, `/teleport`, and [Remote Control](/docs/en/remote-control) are refused | [Cloud sessions](/docs/en/claude-code-on-the-web) and Remote Control are off. An Owner can turn them on once the [unified HIPAA configuration](#cloud-sessions-and-remote-control-under-the-hipaa-configuration) is applied |
| `/feedback` and `/bug` are unavailable | Feedback submission is off |
| Claude can't publish an [artifact](/docs/en/artifacts) | Artifact publishing is off |
| An MCP server or hook that reads `ANTHROPIC_API_KEY` stops authenticating | Claude Code [removes Anthropic credentials](#anthropic-credentials-in-commands-hooks-and-mcp-servers) from the processes it starts |
| Restrictions remain after `/login` to a different organization | The HIPAA status lasts until Claude Code restarts |

### Anthropic credentials in commands, hooks, and MCP servers

With the HIPAA configuration applied, Claude Code removes the credentials it uses to reach Anthropic, such as `ANTHROPIC_API_KEY` and `ANTHROPIC_AUTH_TOKEN`, from the environment of the shell commands, hooks, and MCP servers it starts.

The HIPAA configuration doesn't remove cloud provider or GitHub credentials, so a command that pushes to GitHub or calls another service still works with that developer's access. Your BAA with Anthropic doesn't cover the data it sends there. See the [Implementation Guide](https://trust.anthropic.com/resources?s=l1wrssd9hsbi4gak0tp5a6\&name=%5Banthropic%5D-hipaa-ready-offering-implementation-guide) for the full list of Eligible Services.

## Restrict what Claude Code can reach from a developer's computer

By default, programs that Claude Code starts on a developer's computer can reach the same files and services the developer can.

These programs include:

* Shell commands that Claude runs
* Hooks and local MCP servers, including ones that come from a plugin
* Programs that a [mod](/docs/en/plugins/mods/overview) starts

Those programs keep the developer's access when you [block a connector](/docs/en/mcp#organization-controls-on-connector-tools) and while [WebFetch is off](/docs/en/tools-reference#webfetch-availability). For example, after you block the Slack connector, Claude can't use that connector, but a shell command or hook can still connect to Slack.

To limit what runs and which hosts shell commands can connect to, set these restrictions in [managed settings](#deploy-managed-settings):

| To restrict | Setting |
| :- | :- |
| Which commands Claude runs | [Permission rules](/docs/en/permissions#managed-settings) |
| Which hosts sandboxed shell commands connect to | [Required Bash sandboxing](/docs/en/sandbox-admin-config#enforce-sandboxing-with-managed-settings), with a [locked list of allowed hosts](/docs/en/sandbox-admin-config#keep-developers-from-widening-the-policy) |
| Hooks and mods that developers and their plugins add | The [`allowManagedHooksOnly`](/docs/en/settings-reference#allowmanagedhooksonly) key. Check [what still runs](/docs/en/settings-reference#what-runs-under-allowmanagedhooksonly) when it's set |
| Which MCP servers load | [Managed MCP configuration](/docs/en/managed-mcp), such as an allowlist of servers |
| Where developers install plugins from | [Marketplace allowlist or blocklist](/docs/en/plugins/org#restrict-what-users-can-install) |

Blocking a connector or requiring the sandbox leaves gaps such as these:

* **Plugins with their own MCP server**: blocking a connector doesn't block a plugin that includes its own server for the same service. To block those, [restrict MCP servers](/docs/en/managed-mcp#policy-based-control-with-allowlists-and-denylists) in the managed settings you install on each computer.
* **Programs outside the sandbox**: hooks, local MCP servers, and mods [run outside the sandbox](/docs/en/sandbox-reference#what-runs-outside-the-sandbox), and by default developers can exclude commands from it. Bash sandboxing [isn't a security boundary](/docs/en/sandboxing).

To limit anything else that runs on a developer's computer, use your device management and firewall tools.

## Manage local session data

Claude Code (local mode) and Cowork (local mode) store session data on each developer's computer. Securing and deleting that data is your organization's responsibility.

This section covers data on computers only. Cloud sessions are stored on Anthropic's servers. [Remote Control transcripts](/docs/en/remote-control) are stored there as well as on the computer. See [Data usage](/docs/en/data-usage).

### Claude Code data

[Application data](/docs/en/claude-directory#application-data) lists what Claude Code (local mode) stores on a computer, what its retention sweep deletes after `cleanupPeriodDays`, and what stays until someone deletes it. The same page states what differs in an organization with the HIPAA configuration applied.

The retention sweep runs only when someone starts Claude Code, so a computer where nobody starts it keeps its data.

### Code tab data

The Code tab stores data in these places:

* **Transcripts**: in `~/.claude/projects/`, alongside terminal transcripts. [Cleaned up automatically](/docs/en/claude-directory#cleaned-up-automatically) states when the retention sweep deletes them.
* **The Claude Desktop data folder**: `~/Library/Application Support/Claude` on macOS. On Windows, check all of these folders, because Claude Desktop can leave an older copy behind when it moves its data to another folder:

  * `%APPDATA%\Claude`
  * `%LOCALAPPDATA%\Claude-Data`, including the folders inside it
  * `LocalCache\Roaming\Claude` and `LocalCache\Local\Claude-Data` in `%LOCALAPPDATA%\Packages\Claude_pzs8sxrjxfjjc`, for the installer downloaded from Anthropic
  * `LocalCache\Roaming\Claude` and `LocalCache\Local\Claude-Data` in `%LOCALAPPDATA%\Packages\AnthropicPBC.Claude_fnn82j28hfe8t`, for the Microsoft Store

  With the HIPAA configuration applied, Claude Desktop can delete local Code tab sessions that have been inactive for longer than `cleanupPeriodDays`, including starred ones. It deletes them only while it's running, online, and signed in to your organization as the developer who owns them.
* **Worktrees**: usually in `<project-root>/.claude/worktrees/` or the folder in the [**Worktree location**](/docs/en/desktop#run-a-session-in-its-own-worktree) setting. Check these folders, because Claude Desktop can leave a deleted session's worktree behind. For example, this can happen if the worktree has uncommitted changes, is locked, or can't be removed.

On Windows, `~` means `%USERPROFILE%`.

When Claude Desktop deletes inactive local sessions, it leaves [SSH sessions](/docs/en/desktop-ssh) in the developer's session list, with their titles, folder paths, and branch names, until the developer deletes them. Unsent messages and copies of the conversations can stay on the developer's computer even after that. To find what's left, check the Claude Desktop data folder and the folders in `~/.claude/projects/` whose names start with `ssh-`.

### Cowork data

[Manage Cowork data on each computer](https://claude.com/docs/cowork/hipaa-setup#manage-cowork-data-on-each-computer) lists where Cowork (local mode) stores data and what Claude Desktop deletes.

### Delete session data right away

If your organization needs a developer's session data removed before the [retention sweep](#claude-code-data) deletes it, you can remove most of it with the [`claude purge`](/docs/en/claude-directory#clear-local-data) command.

The purge deletes the following data:

* Transcripts and auto memory in `~/.claude/projects/`
* Entries in the `tasks/`, `debug/`, and `file-history/` folders in `~/.claude/`
* Prompt history in `~/.claude/history.jsonl`
* Project entries in `~/.claude.json`

Before you purge, sign in to the computer as that developer, quit Claude Desktop completely, and exit every Claude Code session running in a terminal or editor. New prompts typed in a session that's still open in a terminal are saved after the purge.

In each environment where the developer uses Claude Code, such as Windows and WSL, run these commands to stop [background sessions](/docs/en/agent-view#manage-sessions-from-the-shell) and then purge the data:

```bash theme={null}
claude daemon stop --any
claude purge --all --yes
```

To see the deletion plan and confirm it first, omit the `--yes` flag.

> [!NOTE]
>
> The `claude purge` command requires Claude Code v2.1.288 or later. On v2.1.126 through v2.1.287, run `claude project purge --all --yes` as the second command.

The purge leaves other data that can contain session content, so check these places too:

* **Background session folders in `~/.claude/jobs/`**: run [`claude rm <id>`](/docs/en/agent-view#manage-sessions-from-the-shell) for each session, where `<id>` is the folder's name. If Claude Code [refuses to delete the session](/docs/en/agent-view#delete-a-session-after-claude-code-refuses), its folder remains.
* **The Claude Desktop data folder and Cowork data**: see [Code tab data](#code-tab-data) and [Cowork data](#cowork-data) for their locations.
* **Other paths, such as pasted text in `~/.claude/paste-cache/`**: [Clear local data](/docs/en/claude-directory#clear-local-data) lists the paths you can delete yourself.

To clear a computer completely, for example before you reassign it, [wipe it](#offboard-a-developer).

### Offboard a developer

Removing a developer's seat or account deletes nothing on their computer, and `/logout` doesn't delete session data either. To remove all of it, you can wipe the computer with your device management tool.

## Related resources

* [Set up Cowork (local mode) for a HIPAA-ready organization](https://claude.com/docs/cowork/hipaa-setup)
* [Deploy managed settings](/docs/en/managed-settings)
* [HIPAA settings example](https://github.com/anthropics/claude-code/tree/main/examples/settings)
* [Enterprise network configuration](/docs/en/network-config)
* [Zero data retention](/docs/en/zero-data-retention)
* [Legal and compliance](/docs/en/legal-and-compliance)
* [Data usage](/docs/en/data-usage)