# Other LLM gateways
Source: https://code.claude.com/docs/en/llm-gateway

Route Claude Code through an LLM gateway your organization already runs. Covers connecting Claude Code to a gateway, rolling one out for your organization, and what Claude Code sends to a gateway.

This section covers using a gateway product your organization already runs, rather than [Claude apps gateway](/docs/en/claude-apps-gateway). For what a gateway is, how it sits between Claude Code and your provider, and how to choose between Claude apps gateway and another product, see the [gateway overview](/docs/en/gateways).

> [!NOTE]
>
> * If you're a developer connecting to an existing gateway: [connect Claude Code to your gateway](/docs/en/llm-gateway-connect)
> * If you're an admin rolling out a gateway for your organization: [deploy and distribute a gateway](/docs/en/llm-gateway-rollout)
> * If you're configuring a gateway product: the [gateway compatibility guide](/docs/en/llm-gateway-protocol)

Any gateway that exposes a [supported API format](/docs/en/llm-gateway-protocol#api-formats) works. Anthropic doesn't endorse, maintain, or audit third-party gateway products, and doesn't support routing Claude Code to non-Claude models through any gateway. Deploy the gateway following its own documentation, then complete the Claude Code side with the [rollout steps below](#roll-out-a-gateway).

## What a gateway provides

A gateway gives your organization one place to manage:

* **Credentials**: the provider key stays server-side; developers hold gateway credentials instead
* **Usage tracking**: attribute usage by developer or team, regardless of which provider serves the request
* **Cost controls**: enforce budgets and rate limits in one place
* **Audit logging**: log every model request for compliance
* **Provider switching**: change the provider in gateway configuration, without touching developer machines

All of these except provider switching apply whether the upstream is Anthropic's API or a [cloud provider](/docs/en/third-party-integrations). Provider switching without reconfiguring developer machines also depends on the gateway exposing a single [Anthropic-format endpoint](/docs/en/llm-gateway-protocol#api-formats) regardless of upstream. A gateway that exposes a provider's own format ties the client configuration to that provider and changes [what Claude Code sends and which defaults it applies](/docs/en/llm-gateway-protocol#how-the-connection-method-changes-client-behavior).

The tradeoff is that the gateway becomes infrastructure your organization operates. Claude Code adds capabilities with each release, and a gateway that doesn't forward them breaks the corresponding features, so the gateway product needs to be kept updated as Claude Code evolves. The [gateway compatibility guide](/docs/en/llm-gateway-protocol) covers what to forward.

## Roll out a gateway

When you're ready to roll out an LLM gateway to your organization, the sequence is the same whichever gateway product you choose:

1. Deploy the gateway and give it your provider credential, so it can authenticate the requests it forwards.
2. Issue each developer a gateway credential, so usage is attributed to the developer and offboarding revokes one credential.
3. Distribute the base URL and a credential through a [managed settings file](/docs/en/managed-settings#delivery-mechanisms) and your secrets tooling. If you don't have settings distribution in place, developers follow the [connect page](/docs/en/llm-gateway-connect) to set the variables themselves.
4. Have each developer [check for the configuration in Claude Code](/docs/en/llm-gateway-connect#check-for-an-existing-configuration), so distribution problems surface before they depend on the gateway.

[Roll out an LLM gateway for your organization](/docs/en/llm-gateway-rollout) walks each step and shows the configuration files to distribute at each one. The gateway is one part of organization setup; for policy enforcement, usage visibility, and data handling decisions, see [Set up Claude Code for your organization](/docs/en/admin-setup).

## Keep sessions on your gateway

To keep a managed machine's local sessions on the gateway at `ANTHROPIC_BASE_URL`, set both of these in your [managed settings file](/docs/en/managed-settings#delivery-mechanisms):

* The [`allowedProviders`](/docs/en/settings-reference#allowedproviders) key, set to `["customEndpoint"]`
* The gateway's `ANTHROPIC_BASE_URL`, in the file's `env` block

Claude Code then sends a local session's model requests to that URL or refuses the session. Requires Claude Code v2.1.285 or later.

If you use a provider-specific endpoint variable such as `ANTHROPIC_BEDROCK_BASE_URL`, see the [`allowedProviders` entry](/docs/en/settings-reference#allowedproviders) for which variable to set in managed settings.

> [!NOTE]
>
> With Desktop signed in to claude.ai, a Cowork session [running directly on the user's machine](/docs/en/managed-settings#where-and-when-a-policy-applies) counts as [`"anthropic"`](/docs/en/settings-reference#allowedproviders). If you omit `"anthropic"` from `allowedProviders` in an MDM policy or managed settings file, that session is refused. If you include it, the list also allows sessions sent to Anthropic directly.

### Traffic that goes directly to Anthropic

When you use the `allowedProviders` key to allow only the gateway at `ANTHROPIC_BASE_URL`, some traffic can still go directly to Anthropic, for example:

* [Cloud sessions](/docs/en/llm-gateway-connect#slack-cloud-sessions-and-remote-control), if a developer has a claude.ai login
* [Voice dictation](/docs/en/voice-dictation) audio, if a developer has a claude.ai login and no [gateway credential](#subscriptions-and-gateways)
* Version checks and telemetry, unless you [turn off nonessential traffic](/docs/en/llm-gateway-connect#turn-off-traffic-outside-the-gateway-path)

## Subscriptions and gateways

While a [gateway credential variable](/docs/en/llm-gateway-connect#set-the-credential-variable) or `apiKeyHelper` is active, requests carry that credential in place of a developer's claude.ai subscription login, and the subscription's usage limits don't apply to them. Claude Code keeps a saved claude.ai login on the machine but doesn't send it with those requests. That traffic is billed per token to whoever owns the credential the gateway forwards, such as your organization's Anthropic Console account, or your Amazon Bedrock, Google Cloud's Agent Platform, or Microsoft Foundry account when the gateway routes there.

[`ANTHROPIC_BASE_URL`](/docs/en/llm-gateway-connect#set-the-base-url-and-credential) is the variable that points Claude Code at the gateway. Setting only that variable, without a gateway credential or [company sign-in](/docs/en/llm-gateway-rollout#set-up-sign-in-with-company-accounts), doesn't replace the subscription. Requests still route through the gateway, but a saved claude.ai login remains the active credential, so its usage limits and billing apply. Gateways that pass this traffic on to Anthropic must forward `Authorization` and the OAuth capability in `anthropic-beta`; see the [request headers reference](/docs/en/llm-gateway-protocol#request-headers).

## Keep dynamic workflows off in gateway sessions

If you turn off [dynamic workflows](/docs/en/workflows) on the [Claude Code admin settings](https://claude.ai/admin-settings/claude-code) page, developers can still run them in sessions where `ANTHROPIC_BASE_URL` points at an LLM gateway. In those sessions, the `Organization policy` line in `/status` reads `not fetched with a custom ANTHROPIC_BASE_URL`. The variable can come from a developer's shell or a settings file, including a repository's `.claude/settings.json`.

To keep workflows off or block gateways, set one of these keys in a [managed settings file or MDM policy](/docs/en/managed-settings#delivery-mechanisms):

* **Keep workflows off**: set [`disableWorkflows`](/docs/en/settings-reference#disableworkflows) to `true`
* **Block gateways**: set [`allowedProviders`](/docs/en/settings-reference#allowedproviders) to `["anthropic"]`. Claude Code then refuses to start a session that uses an LLM gateway or a cloud provider such as Amazon Bedrock. Requires Claude Code v2.1.285 or later.

If you deliver managed settings from [more than one source](/docs/en/managed-settings#how-claude-code-combines-managed-sources), such as a file and [server-managed settings](/docs/en/server-managed-settings), set the same key in each source.

## Related pages

* [Gateway overview](/docs/en/gateways): how a gateway works and how to choose between Claude apps gateway and another product
* [Claude apps gateway](/docs/en/claude-apps-gateway): Anthropic's self-hosted gateway with SSO sign-in and OTLP telemetry
* [Connect Claude Code to an LLM gateway](/docs/en/llm-gateway-connect): set the base URL and credential on your own machine, with per-surface configuration and a troubleshooting table
* [Roll out an LLM gateway for your organization](/docs/en/llm-gateway-rollout): the admin checklist for deploying a gateway, issuing developer credentials, and distributing managed settings
* [Gateway compatibility guide](/docs/en/llm-gateway-protocol): what Claude Code sends to a gateway, for operators configuring one, covering endpoints, headers to forward, and feature pass-through