# Connect Claude Code to an LLM gateway
Source: https://code.claude.com/docs/en/llm-gateway-connect

Point Claude Code at your organization's LLM gateway. Check whether your admin already configured it, or set the base URL and credential yourself, then verify the connection and fix gateway errors.

An [LLM gateway](/docs/en/llm-gateway) is a proxy your organization runs between Claude Code and the model provider. While a [gateway credential](/docs/en/llm-gateway#subscriptions-and-gateways) from your organization is active, Claude Code uses it instead of your personal claude.ai login.

This page is for developers running Claude Code through a gateway their organization operates.

> [!NOTE]
>
> * To deploy a gateway for your organization, see [Roll out an LLM gateway](/docs/en/llm-gateway-rollout)
> * For what Claude Code sends to a gateway, see the [gateway compatibility guide](/docs/en/llm-gateway-protocol)

## Check for an existing configuration

Administrators can distribute the gateway address and credential through [managed settings](/docs/en/managed-settings), device management, or an [`apiKeyHelper`](#rotate-credentials-with-apikeyhelper), so Claude Code picks them up at startup.

To check whether your organization distributed them, follow these steps:

**1. Start Claude Code**

Run `claude`. If it opens on the **Sign in to your organization's gateway** screen, press Enter and sign in with your company account. If it opens to another login screen, ask your administrator how to sign in, or [configure Claude Code yourself](#configure-claude-code-yourself) below.

**2. Check the Status tab**

Once you're in a session, run `/status`, which opens on the **Status** tab, and check these lines:

* `Anthropic base URL`: this line only appears when a gateway address is set. If it isn't there, Claude Code isn't pointed at the gateway; [configure it yourself](#configure-claude-code-yourself) below.
* `Auth token` or `API key`: a line naming `ANTHROPIC_AUTH_TOKEN`, `ANTHROPIC_API_KEY`, or an `apiKeyHelper` confirms a gateway credential is active.
* `Unused API key`: the session isn't using the key in `ANTHROPIC_API_KEY`. If it's your gateway key, turn on the **Use custom API key** option in `/config`.
* `Login method`: if this line names a claude.ai account and no other line shows your gateway credential, [set the credential yourself](#set-the-credential-variable).
* `Gateway sign-in`: this line appears when your organization has you sign in with your company account. If it says `not signed in`, run `/login`.

**3. Send a test message**

Close the `/status` menu and send any prompt in Claude Code. A normal response from Claude, with no error, confirms the gateway connection works.

If the lines in the `/status` menu look right but the message to Claude fails, see the [troubleshooting table](#troubleshoot-gateway-errors).

## Configure Claude Code yourself

To configure Claude Code for the gateway yourself, you need from your gateway team:

* The gateway's base URL
* A credential: a key or token string, or a command that fetches one
  * If your gateway team didn't say which kind of credential it is, the [credential variable section](#set-the-credential-variable) below covers what to try

The sections below cover the configuration in order:

* [Set the credential variable](#set-the-credential-variable) and [set the base URL](#set-the-base-url-and-credential): the two variables every gateway connection needs
* [Verify the connection](#verify-the-connection): confirm it works before persisting anything
* [Configure each surface](#configure-each-surface): if you are using a surface besides the Claude Code CLI, such as VS Code, see how to configure it with your gateway credentials
* [Additional configuration](#additional-configuration): variables some gateways need beyond the base URL and credential, such as a custom header, a credential helper, model discovery, a provider-format base URL, or turning off traffic outside the gateway path. Set these only if your administrator named them or your network restricts egress

### Set the credential variable

To authenticate Claude Code to the gateway, set your credential in an environment variable. Which variable depends on what your gateway team told you:

| Set the credential in | Use when |
| :- | :- |
| `ANTHROPIC_AUTH_TOKEN` | Your gateway team said "bearer token" or "Authorization header" |
| `ANTHROPIC_API_KEY` | Your gateway team said "API key" or "x-api-key" |
| [`apiKeyHelper`](#rotate-credentials-with-apikeyhelper) | The credential rotates or comes from a vault |

If you weren't told which kind, use `ANTHROPIC_AUTH_TOKEN`; the [verification request](#verify-the-connection) below shows how to tell if you need to switch.

### Set the base URL and credential

Set the gateway's base URL and the credential variable you picked above as environment variables. The examples use `ANTHROPIC_AUTH_TOKEN`; swap it for `ANTHROPIC_API_KEY` if that's [the variable you picked](#set-the-credential-variable). You can set them [in your shell](#set-as-shell-environment-variables), which lasts for one terminal session, or [in a Claude Code settings file](#set-in-a-settings-file), which persists across sessions.

For your first connection, start with shell exports and run the [verification request](#verify-the-connection) before moving the values to a settings file.

#### Set as shell environment variables

Replace the values with the ones your gateway team gave you:

> [tab] Bash or Zsh
>
> ```bash theme={null}
> export ANTHROPIC_BASE_URL=https://llm-gateway.example.com
> export ANTHROPIC_AUTH_TOKEN=sk-gateway-key
> ```

> [tab] PowerShell
>
> ```powershell theme={null}
> $env:ANTHROPIC_BASE_URL = "https://llm-gateway.example.com"
> $env:ANTHROPIC_AUTH_TOKEN = "sk-gateway-key"
> ```

Shell exports apply only to that terminal session and programs started from it. An editor launched from the dock or Start menu won't see them. To make the values persist across new terminals, add the same lines to your shell profile, such as `~/.zshrc`, `~/.bashrc`, or your PowerShell `$PROFILE`.

If you export the gateway only in your shell, it doesn't reliably reach background agents hosted by the [supervisor](/docs/en/agent-view#how-background-sessions-are-hosted); see [how each background session sources its gateway](/docs/en/agent-view#llm-gateway). Use a settings file for any gateway that background agents must always route through.

#### Set in a settings file

To keep the configuration across sessions and apply it to [background agents](/docs/en/agent-view#how-background-sessions-are-hosted), set the variables in the `env` block of a [settings file](/docs/en/settings). Settings files have different scopes:

* `~/.claude/settings.json` applies to all your projects. On Windows the path is `%USERPROFILE%\.claude\settings.json`
* `.claude/settings.local.json` applies to one project. Claude Code adds it to your global gitignore when it saves a setting there; if you create it by hand or have Claude write it, add it to your gitignore yourself first so you don't accidentally commit your credential

> [!WARNING]
>
> Don't put the credential in a project's `.claude/settings.json`. That file is committed and shared with everyone who clones the repository.

The `env` block looks the same in either file:

```json theme={null}
{
  "env": {
    "ANTHROPIC_BASE_URL": "https://llm-gateway.example.com",
    "ANTHROPIC_AUTH_TOKEN": "sk-gateway-key"
  }
}
```

When both a shell export and a settings-file `env` block set the same variable, the settings-file value applies. Run `/status` to see which base URL and credential source Claude Code is using.

### Verify the connection

With the variables exported in your shell, send a one-token request to the gateway directly. This confirms the URL and credential work before you open Claude Code, so a failure points at the gateway rather than your configuration. The commands below read the shell variables, so they need the [shell exports](#set-as-shell-environment-variables) even if you also put the values in a settings file.

> [tab] Bash or Zsh
>
> ```bash theme={null}
> curl -sS -w '\n%{http_code}\n' -X POST "$ANTHROPIC_BASE_URL/v1/messages" \
>   -H "Authorization: Bearer $ANTHROPIC_AUTH_TOKEN" \
>   -H "anthropic-version: 2023-06-01" \
>   -H "content-type: application/json" \
>   -d '{"model": "claude-sonnet-4-6", "max_tokens": 1, "messages": [{"role": "user", "content": "."}]}'
> ```

> [tab] PowerShell
>
> ```powershell theme={null}
> Invoke-RestMethod -Method Post -Uri "$env:ANTHROPIC_BASE_URL/v1/messages" `
>   -Headers @{ "Authorization" = "Bearer $env:ANTHROPIC_AUTH_TOKEN"; "anthropic-version" = "2023-06-01" } `
>   -ContentType "application/json" `
>   -Body '{"model": "claude-sonnet-4-6", "max_tokens": 1, "messages": [{"role": "user", "content": "."}]}'
> ```

If your gateway expects keys in the `x-api-key` header, replace the `Authorization` header with `x-api-key: $ANTHROPIC_API_KEY` in the Bash command, or the `"Authorization"` hashtable entry with `"x-api-key" = "$env:ANTHROPIC_API_KEY"` in the PowerShell command.

The response tells you whether the URL and credential work:

* **A response with a `content` field**: the gateway is reachable and the credential works
* **An error naming an unknown model**: the URL and credential work, since the gateway authenticated the request before rejecting the model name
* **`401`**: the credential was rejected. If you guessed the variable, switch to the other one and re-export

#### Confirm in Claude Code

Start `claude` from the same shell so it inherits the exports, send a message, and run `/status`.

On the **Status** tab, the `Anthropic base URL` line should show your gateway address, which confirms requests are routing there; if the line isn't there, the variable didn't reach the session. An `Auth token` or `API key` line naming the variable you set confirms the gateway credential is active rather than a saved claude.ai login.

If the message fails, or `/status` doesn't show the gateway URL, see the [troubleshooting table](#troubleshoot-gateway-errors) below.

### How the credential variable maps to a header

Claude Code picks the HTTP header for your gateway credential by where you set the credential:

| Credential source | Header |
| :- | :- |
| `ANTHROPIC_AUTH_TOKEN` | `Authorization: Bearer` |
| `ANTHROPIC_API_KEY` | `x-api-key` |
| `apiKeyHelper` | Both headers |

A credential in the wrong variable reaches the gateway in a header it doesn't read, and the request fails with `401`.

### Conflicts with an existing login

If you're also signed in to claude.ai, set the gateway variables for the CLI or the [VS Code extension](#vs-code-extension), then finish the switch for your variable:

* **`ANTHROPIC_API_KEY`**: before you send a message, [set it and the base URL in your shell](#set-as-shell-environment-variables), [run `claude`](/docs/en/setup), and approve the key [when asked](#troubleshoot-gateway-errors). Until then, interactive sessions and the extension use your login.
* **`ANTHROPIC_AUTH_TOKEN`**: you're done. It replaces your login right away.

Run `/status` to confirm which credential source is active. If startup shows an auth-conflict warning naming two sources, follow the step that it lists for the credential you want to use. To clear the saved login, run `/logout`. That also clears an API key's approval, so approve the key again afterward.

## Configure each surface

The CLI reads the variables you set [in your shell](#set-as-shell-environment-variables) or [in a settings file](#set-in-a-settings-file). The other surfaces are the VS Code extension, the desktop app, GitHub Actions, the Agent SDK, and the cloud surfaces such as Claude Tag and the web.

### VS Code extension

To set the gateway variables for the [VS Code extension](/docs/en/vs-code), run the **Preferences: Open User Settings (JSON)** command and add them to the `claudeCode.environmentVariables` setting:

```json theme={null}
{
  "claudeCode.environmentVariables": [
    { "name": "ANTHROPIC_BASE_URL", "value": "https://llm-gateway.example.com" },
    { "name": "ANTHROPIC_AUTH_TOKEN", "value": "sk-gateway-key" }
  ]
}
```

To apply the saved setting, run the **Developer: Reload Window** command from the Command Palette.

### Desktop app

The Claude desktop app reads gateway routing from its [third-party inference configuration](https://claude.com/docs/third-party/claude-desktop/gateway).

To use your gateway in the app when your organization hasn't [deployed that configuration](/docs/en/llm-gateway-rollout#distribute-through-managed-settings), enter it yourself:

1. To add the **Developer** menu, select **Help > Troubleshooting > Enable Developer Mode**. The app restarts.
2. Select **Developer > Configure Third-Party Inference**.
3. Enter your gateway base URL. For the credential and the remaining fields, see the [desktop gateway docs](https://claude.com/docs/third-party/claude-desktop/gateway).

If the desktop app shows `Gateway was unreachable`, the app couldn't reach the configured base URL at startup; check the URL and network path with the [curl test above](#verify-the-connection).

With the gateway configuration active, the environment selector doesn't offer Anthropic-hosted cloud environments, and [Remote Control](/docs/en/remote-control) is unavailable.

#### SSH sessions from the desktop app

With a gateway configuration, SSH sessions require Claude Desktop v1.40609.0 or later. Before you connect, check the allowlist and the gateway's address:

* **Allowed hosts**: SSH sessions are off by default. To turn them on, you or your administrator lists the allowed hosts in the [`sshHostAllowlist`](https://claude.com/docs/third-party/claude-desktop/configuration#sshhostallowlist) key of the third-party inference configuration
* **Gateway address**: the remote machine connects to the gateway itself, so a gateway at `localhost` on your computer doesn't work for SSH sessions

See [SSH remote sessions in Claude Desktop on 3P](https://claude.com/docs/third-party/claude-desktop/ssh-remote-sessions). You can also run the CLI on the remote host with [`ANTHROPIC_BASE_URL` and the gateway credential](#set-the-base-url-and-credential) set there.

### GitHub Actions

[Claude Code GitHub Actions](/docs/en/github-actions) reads `ANTHROPIC_BASE_URL`, `ANTHROPIC_API_KEY`, and `ANTHROPIC_CUSTOM_HEADERS` from environment variables. To route the action through your gateway, set the base URL and credential in an `env` block on the action's step.

Remove the `anthropic_api_key` input from the action's step, because the input overrides the `ANTHROPIC_API_KEY` variable. If that leaves the step with no inputs, remove its `with` key too.

For an `x-api-key` gateway, set the base URL and the gateway key:

```yaml theme={null}
steps:
  - uses: anthropics/claude-code-action@v1
    env:
      ANTHROPIC_BASE_URL: https://llm-gateway.example.com
      ANTHROPIC_API_KEY: ${{ secrets.GATEWAY_API_KEY }}
```

For a bearer-token gateway, set both the `ANTHROPIC_API_KEY` and `ANTHROPIC_AUTH_TOKEN` variables to the gateway key:

```yaml theme={null}
steps:
  - uses: anthropics/claude-code-action@v1
    env:
      ANTHROPIC_BASE_URL: https://llm-gateway.example.com
      ANTHROPIC_API_KEY: ${{ secrets.GATEWAY_API_KEY }}
      ANTHROPIC_AUTH_TOKEN: ${{ secrets.GATEWAY_API_KEY }}
```

With a bearer-token gateway, Claude Code sends the `ANTHROPIC_AUTH_TOKEN` value in the `Authorization` header. Keep the `ANTHROPIC_API_KEY` variable to pass the credential check that the action runs before it starts Claude Code.

For the action's other authentication options, including `CLAUDE_CODE_OAUTH_TOKEN` and workload identity federation, see [Claude Code GitHub Actions](/docs/en/github-actions) and the action's [README](https://github.com/anthropics/claude-code-action#readme).

### Agent SDK

The [Agent SDK](/docs/en/agent-sdk/overview) has no gateway-specific options; it passes environment variables to the Claude Code process it spawns. Each SDK accepts an `env` option that sets the spawned process's environment, and the TypeScript and Python SDKs treat it differently:

* TypeScript: the spawned process inherits the parent environment by default, but setting `options.env` replaces the environment entirely. Spread `process.env` into it to keep your gateway variables.
* Python: `ClaudeAgentOptions(env=...)` merges on top of the inherited environment, so gateway variables set in the parent process carry through without spreading.

```ts TypeScript theme={null}
const result = query({
  prompt: "...",
  options: {
    env: {
      ...process.env,
      ANTHROPIC_BASE_URL: "https://llm-gateway.example.com",
      ANTHROPIC_AUTH_TOKEN: process.env.GATEWAY_KEY,
    },
  },
})
```

```python Python theme={null}
options = ClaudeAgentOptions(
    env={
        "ANTHROPIC_BASE_URL": "https://llm-gateway.example.com",
        "ANTHROPIC_AUTH_TOKEN": os.environ["GATEWAY_KEY"],
    }
)
```

### Cloud sessions, Claude Tag, and Remote Control

[Cloud sessions](/docs/en/claude-code-on-the-web) and [Claude Tag](https://claude.com/docs/claude-tag/overview) aren't part of a gateway deployment. To turn cloud sessions off, see [Admin console controls](/docs/en/desktop#admin-console-controls).

[Remote Control](/docs/en/remote-control) and [voice dictation](/docs/en/voice-dictation) both rely on a claude.ai identity: Remote Control to pair a live session with your account, and voice dictation to reach the claude.ai transcription endpoint. They are unavailable while `ANTHROPIC_API_KEY`, `ANTHROPIC_AUTH_TOKEN`, or an `apiKeyHelper` is active. Remote Control is also disabled while `ANTHROPIC_BASE_URL` points at a non-Anthropic host, so signing in with claude.ai isn't enough on its own.

To restore either feature, log in with claude.ai and unset the gateway variables that feature checks. The Remote Control section of `claude doctor` names what is currently blocking Remote Control.

* Voice dictation: unset the gateway credential
* Remote Control: unset the gateway credential and `ANTHROPIC_BASE_URL`

Both features stay unavailable with [company sign-in](/docs/en/llm-gateway-rollout#set-up-sign-in-with-company-accounts).

## Additional configuration

These settings cover cases beyond the base URL and credential. Set them only if your administrator's instructions, your network's egress rules, or the [troubleshooting table](#troubleshoot-gateway-errors) call for one.

### Send additional headers

Some gateways route or tag requests using a custom header in addition to the credential, for example a tenant identifier or a routing key. To send one, set [`ANTHROPIC_CUSTOM_HEADERS`](/docs/en/env-vars) with one `Name: Value` pair per line. The example below adds a routing header named `X-Org-Route`:

> [tab] Bash or Zsh
>
> ```bash theme={null}
> export ANTHROPIC_CUSTOM_HEADERS="X-Org-Route: prod"
> ```

> [tab] PowerShell
>
> ```powershell theme={null}
> $env:ANTHROPIC_CUSTOM_HEADERS = "X-Org-Route: prod"
> ```

You can also set `ANTHROPIC_CUSTOM_HEADERS` in the `env` block of a settings file. Use `\n` between pairs there, since JSON strings can't span multiple lines:

```json theme={null}
{
  "env": {
    "ANTHROPIC_CUSTOM_HEADERS": "X-Org-Route: prod\nX-Tenant: example"
  }
}
```

Routing and tenant header names like these count as [headers that need approval](/docs/en/server-managed-settings#environment-variables-and-the-approval-dialog). When the headers come from a project settings file, Claude Code applies them under the [rules for when it applies `env` values](/docs/en/settings-reference#when-claude-code-applies-env-values).

To send a short-lived token in an extra header, set the [`customHeadersHelper`](/docs/en/settings-reference#customheadershelper) settings key to a command that prints the header as JSON. For a credential in `Authorization` or `x-api-key`, use the [`apiKeyHelper`](#rotate-credentials-with-apikeyhelper) key.

### Add gateway models to the model picker

To select your gateway's models from the `/model` picker, set `CLAUDE_CODE_ENABLE_GATEWAY_MODEL_DISCOVERY=1` in your shell.

To save the variable instead, add it to the `env` block of `~/.claude/settings.json`:

```json theme={null}
{
  "env": {
    "CLAUDE_CODE_ENABLE_GATEWAY_MODEL_DISCOVERY": "1"
  }
}
```

Claude Code then queries the gateway for its model list at startup. It adds the IDs that contain `claude` or `anthropic` to the picker, unless a [`modelPicker` lineup](/docs/en/settings-reference#modelpicker) replaces the built-in options. For other names, see [Add a custom model option](/docs/en/model-config#add-a-custom-model-option).

To confirm discovery ran, start `claude --debug` and look for the `[gatewayDiscovery]` lines in the debug log at `~/.claude/debug/<session-id>.txt`. The first time discovery succeeds, Claude Code logs how many models it cached, and it logs again only when the gateway's list changes. A `404`, timeout, or redirect appears there too. For when discovery runs, what it filters, and the response format gateways serve, see the [model discovery reference](/docs/en/llm-gateway-protocol#model-discovery).

### Rotate credentials with apiKeyHelper

An `apiKeyHelper` is a command Claude Code runs to fetch your gateway credential, instead of reading it from a static environment variable.

Use a helper when the credential expires on a schedule, comes from a vault or SSO command, or your administrator told you to configure one. If your credential is a fixed string you set once, the [credential variable](#set-the-credential-variable) is all you need and you can skip this section.

The helper is any shell command that prints the current credential to stdout. Claude Code runs it through your system shell, so on Windows it can be an executable or a PowerShell invocation. Make the command print nothing but the credential. On Claude Code v2.1.227 or later, a banner or a log line printed alongside the key makes the [helper fail](/docs/en/errors#your-apikeyhelper-script-is-failing). Write the script, make it executable, and reference it from `apiKeyHelper` in your [settings file](/docs/en/settings):

> [tab] Bash or Zsh
>
> For example, a script that reads from a vault:
>
> ```bash theme={null}
> #!/bin/bash
> vault kv get -field=api_key secret/llm-gateway/claude-code
> ```
>
> Reference its path in `~/.claude/settings.json`:
>
> ```json theme={null}
> {
>   "apiKeyHelper": "~/bin/get-gateway-key.sh"
> }
> ```

> [tab] PowerShell
>
> For example, a script that reads from a vault:
>
> ```powershell theme={null}
> vault kv get -field=api_key secret/llm-gateway/claude-code
> ```
>
> Reference the PowerShell invocation in `%USERPROFILE%\.claude\settings.json`, escaping the backslashes in the JSON string:
>
> ```json theme={null}
> {
>   "apiKeyHelper": "powershell -NoProfile -File C:\\scripts\\get-gateway-key.ps1"
> }
> ```

Claude Code caches the helper's output for five minutes by default and re-runs the helper after the cache lifetime elapses. To change the lifetime, set `CLAUDE_CODE_API_KEY_HELPER_TTL_MS` in milliseconds, for example `CLAUDE_CODE_API_KEY_HELPER_TTL_MS=900000` for 15 minutes.

See [`apiKeyHelper`](/docs/en/settings-reference#apikeyhelper) for the other cases in which Claude Code re-runs the helper.

The helper's value is sent in both the `Authorization` and `x-api-key` headers, so it works whichever header your gateway reads.

### Turn off traffic outside the gateway path

The gateway carries model requests, but Claude Code also sends nonessential background traffic outside the gateway path, to Anthropic and to third-party services such as GitHub: version checks, telemetry, release notes, and similar requests. On a network that only allows egress to the gateway, these requests fail and can appear as blocked connections in your egress monitoring.

To turn that traffic off, set `CLAUDE_CODE_DISABLE_NONESSENTIAL_TRAFFIC=1` alongside the gateway variables, in the same shell exports or settings-file `env` block:

> [tab] Bash or Zsh
>
> ```bash theme={null}
> export CLAUDE_CODE_DISABLE_NONESSENTIAL_TRAFFIC=1
> ```

> [tab] PowerShell
>
> ```powershell theme={null}
> $env:CLAUDE_CODE_DISABLE_NONESSENTIAL_TRAFFIC = "1"
> ```

Setting the variable also has these effects:

* It disables auto-updates, so plan for another update path, such as your package manager or managed distribution.
* It suppresses the [fast mode](/docs/en/fast-mode) availability check. On the Anthropic API, if `/fast` then reports that fast mode is unavailable, see [use fast mode behind proxies and LLM gateways](/docs/en/fast-mode#use-fast-mode-behind-proxies-and-llm-gateways) to restore fast mode.

The variable leaves these requests on, and each has its own control:

* The WebFetch tool's [domain safety check](/docs/en/data-usage#webfetch-domain-safety-check) isn't affected and still calls `api.anthropic.com`. Turn it off separately with `skipWebFetchPreflight: true` in [settings](/docs/en/settings) if your network blocks that host.
* Claude Code still adds the official plugin marketplace the first time you start an interactive terminal session. To stop that, see [Plugin marketplace requests](/docs/en/claude-apps-gateway-deploy#plugin-marketplace-requests).

For each telemetry stream and the variable that controls it, see [telemetry services](/docs/en/data-usage#telemetry-services).

### Route to a cloud provider through a gateway

To route to a cloud provider through a gateway, set a provider-specific base URL variable in place of `ANTHROPIC_BASE_URL`.

Use one only if your gateway team specifically named Amazon Bedrock, Google Cloud's Agent Platform, Microsoft Foundry, or the Claude Platform on AWS. If the [verification request](#verify-the-connection) above returned JSON, you can skip this section.

Set the block for the provider your gateway team named. The skip-auth variables in the Amazon Bedrock, Google Cloud's Agent Platform, and Claude Platform on AWS blocks tell Claude Code not to sign requests with the cloud provider's credentials, since the gateway holds those. If the gateway also needs its own token, where you put it depends on the provider:

* **Amazon Bedrock, Google Cloud's Agent Platform, or Claude Platform on AWS**: add `ANTHROPIC_AUTH_TOKEN` after the block. Claude Code sends it to the gateway as an `Authorization: Bearer` header. For a credential in a different scheme or header, use [`ANTHROPIC_CUSTOM_HEADERS`](#send-additional-headers) instead. Keep the skip-auth variable set either way, since without it Claude Code removes any `Authorization` header that `ANTHROPIC_AUTH_TOKEN`, an [`apiKeyHelper`](#rotate-credentials-with-apikeyhelper), or `ANTHROPIC_CUSTOM_HEADERS` would add.
* **Microsoft Foundry**: use `ANTHROPIC_FOUNDRY_API_KEY` as [its block](#microsoft-foundry) shows

#### Amazon Bedrock

Leave `AWS_BEARER_TOKEN_BEDROCK` unset when the gateway issues its own credential. If you set it, Claude Code sends that [Amazon Bedrock API key](/docs/en/amazon-bedrock#2-configure-aws-credentials) as the `Authorization` header instead of your gateway token, even with `CLAUDE_CODE_SKIP_BEDROCK_AUTH` set.

> [tab] Bash or Zsh
>
> ```bash theme={null}
> export ANTHROPIC_BEDROCK_BASE_URL=https://llm-gateway.example.com/bedrock
> export CLAUDE_CODE_SKIP_BEDROCK_AUTH=1
> export CLAUDE_CODE_USE_BEDROCK=1
> ```

> [tab] PowerShell
>
> ```powershell theme={null}
> $env:ANTHROPIC_BEDROCK_BASE_URL = "https://llm-gateway.example.com/bedrock"
> $env:CLAUDE_CODE_SKIP_BEDROCK_AUTH = "1"
> $env:CLAUDE_CODE_USE_BEDROCK = "1"
> ```

#### Google Cloud's Agent Platform

Replace the project ID and region with your own values. Claude Code includes both in the path of each request it sends to the gateway:

> [tab] Bash or Zsh
>
> ```bash theme={null}
> export ANTHROPIC_VERTEX_BASE_URL=https://llm-gateway.example.com/vertex
> export ANTHROPIC_VERTEX_PROJECT_ID=your-gcp-project-id
> export CLAUDE_CODE_SKIP_VERTEX_AUTH=1
> export CLAUDE_CODE_USE_VERTEX=1
> export CLOUD_ML_REGION=us-east5
> ```

> [tab] PowerShell
>
> ```powershell theme={null}
> $env:ANTHROPIC_VERTEX_BASE_URL = "https://llm-gateway.example.com/vertex"
> $env:ANTHROPIC_VERTEX_PROJECT_ID = "your-gcp-project-id"
> $env:CLAUDE_CODE_SKIP_VERTEX_AUTH = "1"
> $env:CLAUDE_CODE_USE_VERTEX = "1"
> $env:CLOUD_ML_REGION = "us-east5"
> ```

The block covers routing and authentication. The region overrides and model pins from the [Agent Platform setup](/docs/en/google-vertex-ai#4-configure-claude-code) apply through a gateway as well:

* **Per-model regions**: if your gateway serves some models from a region other than `CLOUD_ML_REGION`, set the matching `VERTEX_REGION_CLAUDE_*` variable for each, for example `VERTEX_REGION_CLAUDE_4_6_SONNET=europe-west1`. The [environment variables reference](/docs/en/env-vars) lists the exact names.
* **Model versions**: pin `ANTHROPIC_DEFAULT_OPUS_MODEL`, `ANTHROPIC_DEFAULT_SONNET_MODEL`, and `ANTHROPIC_DEFAULT_HAIKU_MODEL` as in [Pin model versions](/docs/en/google-vertex-ai#5-pin-model-versions). Setting `ANTHROPIC_DEFAULT_HAIKU_MODEL` also moves background tasks such as session titles to that model, and that section explains which model runs them otherwise.
* **Model capabilities**: if you pin a model ID that your Claude Code version doesn't recognize, features such as effort levels or extended thinking can stay disabled on it. Declare what the model supports with [`ANTHROPIC_DEFAULT_OPUS_MODEL_SUPPORTED_CAPABILITIES`](/docs/en/model-config#customize-pinned-model-display-and-capabilities) and its Sonnet and Haiku counterparts.

#### Microsoft Foundry

Put the gateway's credential in `ANTHROPIC_FOUNDRY_API_KEY`; it is sent to the gateway as the `x-api-key` header. A gateway that expects a bearer token can take [`ANTHROPIC_FOUNDRY_AUTH_TOKEN`](/docs/en/env-vars) instead. Claude Code sends that value as the `Authorization: Bearer` header, and it takes precedence over `ANTHROPIC_FOUNDRY_API_KEY` when both are set.

For a gateway that injects its own `Authorization` header, set `CLAUDE_CODE_SKIP_FOUNDRY_AUTH=1` and leave both credential variables unset. Claude Code then sends requests without an Azure credential and preserves the `Authorization` header you supply, for example through `ANTHROPIC_CUSTOM_HEADERS`.

> [tab] Bash or Zsh
>
> ```bash theme={null}
> export ANTHROPIC_FOUNDRY_BASE_URL=https://llm-gateway.example.com/foundry
> export ANTHROPIC_FOUNDRY_API_KEY=sk-gateway-key
> export CLAUDE_CODE_USE_FOUNDRY=1
> ```

> [tab] PowerShell
>
> ```powershell theme={null}
> $env:ANTHROPIC_FOUNDRY_BASE_URL = "https://llm-gateway.example.com/foundry"
> $env:ANTHROPIC_FOUNDRY_API_KEY = "sk-gateway-key"
> $env:CLAUDE_CODE_USE_FOUNDRY = "1"
> ```

#### Claude Platform on AWS

See [Claude Platform on AWS](/docs/en/claude-platform-on-aws) for the workspace ID.

> [tab] Bash or Zsh
>
> ```bash theme={null}
> export ANTHROPIC_AWS_BASE_URL=https://llm-gateway.example.com/anthropic-aws
> export ANTHROPIC_AWS_WORKSPACE_ID=wrkspc_01ABCDEFGHIJKLMN
> export CLAUDE_CODE_SKIP_ANTHROPIC_AWS_AUTH=1
> export CLAUDE_CODE_USE_ANTHROPIC_AWS=1
> ```

> [tab] PowerShell
>
> ```powershell theme={null}
> $env:ANTHROPIC_AWS_BASE_URL = "https://llm-gateway.example.com/anthropic-aws"
> $env:ANTHROPIC_AWS_WORKSPACE_ID = "wrkspc_01ABCDEFGHIJKLMN"
> $env:CLAUDE_CODE_SKIP_ANTHROPIC_AWS_AUTH = "1"
> $env:CLAUDE_CODE_USE_ANTHROPIC_AWS = "1"
> ```

#### Confirm the provider route

Start `claude` from the shell where you set the block and run `/status`. With the Amazon Bedrock block, the **Status** tab shows rows like these:

```text theme={null}
API provider: Amazon Bedrock
Bedrock base URL: https://llm-gateway.example.com/bedrock
AWS auth skipped
```

The other blocks produce the same rows under their provider's names, for example `Vertex base URL` and `GCP auth skipped` for Google Cloud's Agent Platform; the Microsoft Foundry block shows an auth skipped row only if you set `CLAUDE_CODE_SKIP_FOUNDRY_AUTH`. If you also route through a corporate proxy, a `Proxy` row shows the proxy URL. If the base URL row is missing, the variable didn't reach the session.

## Troubleshoot gateway errors

These are the most common errors when running Claude Code through a gateway, with the gateway-side cause and the fix:

| Error | Cause | Fix |
| :- | :- | :- |
| A startup warning naming two credential sources and ending in `auth may not work as expected`. Older versions show `Auth conflict: Both a token (SOURCE) and an API key (SOURCE) are set` instead. | Two credential sources are set | Follow the step that the warning lists for the credential you want to use |
| `401` errors naming an invalid or unrecognized token, such as LiteLLM's `Invalid proxy server token passed` | The credential isn't one the gateway issued, or it's in a header the gateway doesn't read | Check which variable your credential kind needs in the [credential table](#set-the-credential-variable). If the key was revoked, regenerate it at the gateway |
| `Your apiKeyHelper script is failing`, or `apiKeyHelper failed:` on stderr in non-interactive mode | The command in the [`apiKeyHelper`](/docs/en/settings-reference#apikeyhelper) setting didn't produce a usable key, so requests carry a placeholder key | Run the command directly to see why it fails, and re-authenticate with your credential provider if it reports an expired session; see [the error reference](/docs/en/errors#your-apikeyhelper-script-is-failing) |
| `Connection refused — a firewall or proxy may be blocking it (ConnectionRefused)` when nothing answers at the address, or `Can't reach the API server — check your internet or DNS (ENOTFOUND)` when the hostname doesn't resolve, often after a silent pause while Claude Code [retries with backoff](/docs/en/errors#automatic-retries). The code in parentheses varies; [Unable to connect to API](/docs/en/errors#unable-to-connect-to-api) covers the code spellings and the earlier wording | Nothing answered at the base URL: the address is wrong, or a VPN or firewall blocks the path to the gateway | Run the [curl test above](#verify-the-connection), which fails immediately with the same cause, and confirm the URL and network path with your gateway team |
| `API returned an empty or malformed response (HTTP 200)` | The gateway or an intermediate proxy returned a non-API response, often an HTML error or login page | Test with the [curl request above](#verify-the-connection); fix the gateway route that answers with something other than a Claude API response. [The error reference](/docs/en/errors#api-returned-an-empty-or-malformed-response) explains the detail the message reports |
| `400` errors naming `context_management`, `Extra inputs are not permitted`, or other unrecognized fields | The gateway forwards requests to an upstream that rejects fields Claude Code sends to Anthropic-format endpoints | Set `CLAUDE_CODE_DISABLE_EXPERIMENTAL_BETAS=1`, which suppresses most pre-release fields; see [feature pass-through](/docs/en/llm-gateway-protocol#feature-pass-through). Some betas aren't gated by this flag; for those, set the matching `CLAUDE_CODE_USE_*` provider variable so Claude Code sends only what that provider accepts. For steps that depend on which field the message names, see [Extra inputs are not permitted](/docs/en/errors#extra-inputs-are-not-permitted) |
| `400` errors naming `thinking` or `adaptive`, such as `Input tag 'adaptive' found` | The upstream model build doesn't accept adaptive reasoning, which Claude Code requests for Claude Opus 4.6, Claude Sonnet 4.6, Claude Haiku 5.5, Claude Fable 5, and later models | Upgrade the gateway's upstream. On Opus 4.6 and Sonnet 4.6, `CLAUDE_CODE_DISABLE_ADAPTIVE_THINKING=1` works instead. The [model configuration](/docs/en/model-config) capability variables apply only to the provider configurations, such as `CLAUDE_CODE_USE_BEDROCK` and `CLAUDE_CODE_USE_VERTEX`, not behind an `ANTHROPIC_BASE_URL` gateway |
| `400` errors stating a context or token limit in the gateway's own words, such as `prompt token count of N exceeds the limit of M` | The gateway enforces a smaller context than the model's native window and rewrites the upstream error. When Claude Code doesn't recognize the rewritten error as a [too-long error](/docs/en/errors#prompt-is-too-long), it doesn't compact and retry automatically. | To recover the session, run [`/rewind`](/docs/en/checkpointing#rewind-and-summarize), select the prompt that first returned the error, and restore the conversation. Then clear the input and run `/compact`. If that fails too, rewind further. To prevent the error, set `CLAUDE_CODE_AUTO_COMPACT_WINDOW` to the gateway's limit. The minimum value is 100,000 tokens. Also set `CLAUDE_CODE_MAX_OUTPUT_TOKENS` below the gateway model's output limit |
| `400` errors on every request, in the gateway's own words rejecting a tool's input schema or its `pattern`, on Claude Code v2.1.265 through v2.1.267 | In a gradual rollout on those versions, the [Artifact tool](/docs/en/artifacts#availability) schema carries a regular expression with `\p{...}` Unicode character classes. The Anthropic API accepts it, but a gateway or upstream that checks each tool schema's `pattern` with its own regex engine rejects the whole request | Update to v2.1.268 or later, which doesn't send the regular expression. On an affected version, [turn artifacts off](/docs/en/artifacts#disable-artifacts), which removes the tool and its schema from requests |
| `400` errors on every request, in the gateway's own words rejecting an unrecognized tool type, such as `Input tag 'advisor_20260301'`, on Claude Code v2.1.275 | In a gradual rollout on that version, requests carry an [advisor tool](/docs/en/advisor) entry even with the advisor off. The Anthropic API accepts it, but a gateway or upstream that validates tool types rejects the whole request; one that [forwards request body fields unchanged](/docs/en/llm-gateway-protocol#forward-as-open-lists) passes it through unaffected. The entry is a declaration that carries no conversation content | Update to v2.1.276 or later, which doesn't send the entry behind an `ANTHROPIC_BASE_URL` gateway unless you turn the advisor on. On v2.1.275, set [`CLAUDE_CODE_DISABLE_ADVISOR_TOOL=1`](/docs/en/env-vars), which removes the entry from requests |
| Models missing from the `/model` picker | Gateway model names aren't in Claude Code's built-in list, or Claude Code is showing a [`modelPicker`](/docs/en/settings-reference#modelpicker) lineup that replaces the built-in options | Enable [gateway model discovery](#add-gateway-models-to-the-model-picker) for IDs that contain `claude` or `anthropic`, or add names with the [model configuration](/docs/en/model-config) variables. If Claude Code shows a replacing `modelPicker` lineup, add the gateway models to it, or ask your administrator to add them when managed settings supply it |
| `/fast` reports `Fast mode unavailable due to network connectivity issues` while inference requests work | The [fast mode](/docs/en/fast-mode) availability check goes directly to `api.anthropic.com` and doesn't follow `ANTHROPIC_BASE_URL`, so blocked direct egress fails the check | Allowlist `api.anthropic.com` if egress is blocked, or set a skip variable. See [use fast mode behind proxies and LLM gateways](/docs/en/fast-mode#use-fast-mode-behind-proxies-and-llm-gateways) |
| `/fast` reports `Fast mode is currently unavailable` in a session that authenticates with a gateway-issued key in `ANTHROPIC_API_KEY` | While `ANTHROPIC_BASE_URL` points at your gateway and the key isn't in the format of an Anthropic API key, Claude Code doesn't send the [fast mode](/docs/en/fast-mode) availability check. Without an earlier successful check cached, it treats fast mode as unavailable | Set `CLAUDE_CODE_SKIP_FAST_MODE_NETWORK_ERRORS=1`; see [use fast mode behind proxies and LLM gateways](/docs/en/fast-mode#use-fast-mode-behind-proxies-and-llm-gateways) |
| `/fast` reports `Fast mode has been disabled by your organization` in a session authenticated with `ANTHROPIC_AUTH_TOKEN`, even though the organization has fast mode enabled | The availability check requires a claude.ai login or an API key; with only a bearer token, Claude Code treats fast mode as disabled without sending the check | Set `CLAUDE_CODE_SKIP_FAST_MODE_ORG_CHECK=1`; see [use fast mode behind proxies and LLM gateways](/docs/en/fast-mode#use-fast-mode-behind-proxies-and-llm-gateways) |
| `/feedback` saves a local file in a session that uses `ANTHROPIC_BASE_URL` with a gateway credential | Behind a gateway, `ANTHROPIC_AUTH_TOKEN` and a key that isn't in the format of an Anthropic API key aren't Anthropic credentials. Without an Anthropic credential, Claude Code writes the report to a local archive under `~/.claude/feedback-bundles/` instead of sending it | Send the file to your Anthropic account representative or attach it to a support request. See [telemetry services](/docs/en/data-usage#telemetry-services) |
| `User OAuth refresh failed (HTTP 404)` on Claude Code v2.1.358 or earlier | You [signed in without an API key](/docs/en/authentication#sign-in-without-an-api-key). Those versions ask the gateway to renew that sign-in, and a gateway that only serves models can't | [Update](/docs/en/setup#update-claude-code) to v2.1.359 or later, which renews the sign-in at `platform.claude.com`. If your release channel doesn't have that version yet, [set a credential that your gateway accepts](#set-the-credential-variable) to override the sign-in |
| `This sign-in renews at https://platform.claude.com, even with ANTHROPIC_BASE_URL set. Allow it on your network` | You [signed in without an API key](/docs/en/authentication#sign-in-without-an-api-key), and Claude Code can't reach `platform.claude.com`, where it renews that sign-in | Allow `platform.claude.com` on your network. If you can't, [set a credential that your gateway accepts](#set-the-credential-variable) to override the sign-in |
| Claude Code asks you to log in after the [curl test](#verify-the-connection) succeeds | The CLI has no credential of its own. In an interactive session, an `env` block in a project's `.claude/settings.json` or `.claude/settings.local.json` applies only after the first-run wizard and [trust prompt](/docs/en/permissions#what-runs-before-you-trust-a-folder) | Set `ANTHROPIC_AUTH_TOKEN` somewhere Claude Code reads before first-run setup: a shell export, the `env` block in `~/.claude/settings.json`, or managed settings. If your gateway reads the `x-api-key` header, add the [`apiKeyHelper` setting](#rotate-credentials-with-apikeyhelper) to `~/.claude/settings.json` or managed settings instead |
| `ANTHROPIC_API_KEY` is set but ignored, with no prompt | The key needs a one-time approval in interactive sessions, and a previously declined key is ignored without asking again | Enable it under `/config` with the `Use custom API key` option |
| `This machine's managed settings require a first-party login`, or [`Administrator policy requires a Cloud gateway sign-in`](/docs/en/errors#administrator-policy-requires-a-cloud-gateway-sign-in) when managed settings set `forceLoginMethod` to `"gateway"` or also set `forceLoginGatewayUrl` | Managed settings include `forceLoginMethod` or `forceLoginOrgUUID`, which cannot coexist with `ANTHROPIC_API_KEY`, `ANTHROPIC_AUTH_TOKEN`, or `apiKeyHelper` | Your administrator must remove `forceLoginMethod`, `forceLoginOrgUUID`, and `forceLoginGatewayUrl` from managed settings to use gateway credentials, or remove the gateway credential and use the sign-in the managed settings require. The two cannot be combined |
| `403` with an HTML body such as `403 Forbidden`, when the gateway's own logs show no request received | A web application firewall or reverse proxy in front of the gateway blocked the request body before it reached the gateway. Claude Code prompts include XML-style tags and source code that match cross-site-scripting body rules, so a short curl test passes while a real session doesn't | Exempt the gateway's `/v1/messages` path from request-body inspection. On AWS WAF this is the `CrossSiteScripting_Body` managed rule; on nginx with ModSecurity it is the equivalent OWASP CRS body rules |
| Certificate or TLS errors such as `SSL certificate verification failed` or `Self-signed certificate detected`, when the [curl test](#verify-the-connection) succeeds | Claude Code's runtime isn't trusting the same certificate authority that `curl` uses. Common behind corporate TLS-inspection proxies | Set `NODE_EXTRA_CA_CERTS` to the CA bundle path; see [CA certificate store](/docs/en/network-config#ca-certificate-store) |

If Claude Code prompts you to log in repeatedly after removing gateway configuration, the cause is usually credential storage rather than the gateway; see [authentication errors](/docs/en/errors#authentication-errors).

## Related resources

* [LLM gateways overview](/docs/en/llm-gateway): what a gateway is and how it interacts with claude.ai subscriptions
* [Roll out an LLM gateway for your organization](/docs/en/llm-gateway-rollout): the admin-facing checklist for deploying and distributing gateway configuration
* [Gateway compatibility guide](/docs/en/llm-gateway-protocol): what Claude Code sends to a gateway, including the headers and fields the gateway must forward
* [Settings](/docs/en/settings): where settings files live and how the `env` block is read
* [Authentication](/docs/en/authentication): how credential variables, `apiKeyHelper`, and OAuth login interact