# Claude Code gateway compatibility guide
Source: https://code.claude.com/docs/en/llm-gateway-protocol

Keep an LLM gateway compatible with Claude Code: the endpoints it calls, the headers and body fields to forward, and what breaks when they're stripped.

This page documents the requests Claude Code sends to a gateway, including the endpoints it calls, the headers and body fields the gateway must forward, and which features stop working when it doesn't. It is written for operators configuring a gateway product to work with Claude Code.

The [Claude apps gateway](/docs/en/claude-apps-gateway), Anthropic's self-hosted gateway, serves its own endpoint reference at `GET /protocol`, covering that gateway's sign-in, inference, managed settings, model discovery, and telemetry endpoints.

> [!NOTE]
>
> * To roll out an existing or third-party gateway for your organization, see [Roll out an LLM gateway](/docs/en/llm-gateway-rollout)
> * If you're an individual developer authenticating Claude Code to a gateway with a credential you were given, see [Connect Claude Code to an LLM gateway](/docs/en/llm-gateway-connect)

## API formats

A gateway must expose at least one of the following API formats to Claude Code clients.

| Format | Selected by | Endpoints | Forward unchanged |
| :- | :- | :- | :- |
| Anthropic Messages | `ANTHROPIC_BASE_URL` | `/v1/messages`, `/v1/messages/count_tokens` (optional) | `anthropic-beta` and `anthropic-version` request headers, plus `Authorization` when a [claude.ai login](#request-headers) authenticates the request to Anthropic |
| Amazon Bedrock InvokeModel | `ANTHROPIC_BEDROCK_BASE_URL` with `CLAUDE_CODE_USE_BEDROCK=1` | `/model/{model}/invoke`, `/model/{model}/invoke-with-response-stream`, `/model/{model}/count-tokens` (optional) | `anthropic_beta` and `anthropic_version` request body fields |
| Google Cloud's Agent Platform rawPredict | `ANTHROPIC_VERTEX_BASE_URL` with `CLAUDE_CODE_USE_VERTEX=1` | `:rawPredict`, `:streamRawPredict`, `count-tokens:rawPredict` (optional) | `anthropic-beta` and `anthropic-version` request headers, and the `anthropic_version` request body field |

> [!NOTE]
>
> Google Cloud's Agent Platform is Google Cloud's Claude endpoint, formerly Vertex AI. Its variable names keep the `VERTEX` spelling.

### Foundry and Claude Platform on AWS

Microsoft Foundry and the [Claude Platform on AWS](/docs/en/claude-platform-on-aws) implement the Anthropic Messages format. Claude Code routes to them through their own variables, `ANTHROPIC_FOUNDRY_BASE_URL` and `ANTHROPIC_AWS_BASE_URL`, but a gateway fronting either implements the Anthropic Messages row in [API formats](#api-formats). A gateway fronting the Claude Platform on AWS must also forward the `anthropic-workspace-id` header, which [that platform requires on every request](/docs/en/claude-platform-on-aws#2-configure-claude-code).

### Optional endpoints and startup traffic

The token-counting endpoints are optional. If you omit them, Claude Code estimates context usage from character counts.

On a [Claude apps gateway](/docs/en/claude-apps-gateway), Claude Code can respond to a `501` from token counting by sending a billed model request to get the count. It sends the billed request in these sessions:

* Sessions signed in through `/login`
* Claude Desktop sessions, when the gateway policy has [`code` settings](/docs/en/claude-apps-gateway-config#choose-cli-or-code)

Match on the path, not the full URL:

* Inference requests post to `/v1/messages?beta=true`
* The Google Cloud's Agent Platform method suffixes attach to the publisher model path, as in `/projects/{project}/locations/{location}/publishers/anthropic/models/{model}:streamRawPredict`

Your gateway also receives these requests, depending on its API format:

* **Anthropic Messages**: a `HEAD /api/hello` connection-warming probe at startup, which the gateway can reject. Claude Code skips the probe when an HTTP proxy or client certificate is configured
* **Amazon Bedrock**: a `GET /inference-profiles?type=SYSTEM_DEFINED` request, plus `GET /inference-profiles/{profile}` lookups when the configured model is an inference profile

Sessions that go through a gateway aren't eligible for the HIPAA configuration. [Check how developers sign in and connect](/docs/en/hipaa-setup#check-how-developers-sign-in-and-connect) lists which sign-in and connection methods are. See [The HIPAA configuration behind a gateway](/docs/en/llm-gateway-rollout#the-hipaa-configuration-behind-a-gateway).

The [fast mode](/docs/en/fast-mode) availability check and the [WebFetch domain safety check](/docs/en/data-usage#webfetch-domain-safety-check) call `api.anthropic.com` directly. On a network that blocks direct egress to that host, fast mode can report a connectivity error while inference through the gateway keeps working. To restore fast mode, see [Use fast mode behind proxies and LLM gateways](/docs/en/fast-mode#use-fast-mode-behind-proxies-and-llm-gateways).

### Streaming

Claude Code reads each streaming inference response event by event as it arrives, so the way your gateway relays the stream affects what the user sees:

* If your gateway buffers a response until it is complete, Claude Code stalls.
* Claude Code expects each response's full event sequence, in order, through the final `message_delta` and `message_stop` events. If the body ends cleanly after a content block has started but before that final `message_delta`, Claude Code treats the response as a dropped connection. [The response above may be incomplete](/docs/en/errors#the-response-above-may-be-incomplete) describes what the user sees then, and [Automatic retries](/docs/en/errors#automatic-retries) says when Claude Code re-issues the request instead.
* When an Amazon Bedrock guardrail blocks a reply, the events Bedrock sends can reference a content block whose `content_block_stop` already arrived, and Claude Code relies on receiving them as sent. [AWS Guardrails](/docs/en/amazon-bedrock#aws-guardrails) describes how that reply ends.
* Claude Code aborts a streaming response once no bytes reach it for longer than its [streaming idle timeout](/docs/en/network-config#streaming-idle-watchdogs). During a long thinking pause, the upstream's SSE `ping` events can be the only bytes on the stream, so a gateway that strips or buffers them can trip that timeout partway through a response. A gateway that translates from an upstream without pings, such as Amazon Bedrock's binary event stream, has the same gap unless it emits its own `ping` events.
* On the [Amazon Bedrock InvokeModel format](#api-formats), Claude Code reads the `/model/{model}/invoke-with-response-stream` response as the binary `application/vnd.amazon.eventstream` body Bedrock returns, and can't parse it once a gateway converts it to server-sent events or rewrites that `Content-Type` header. [Streaming errors behind a gateway or proxy](/docs/en/amazon-bedrock#streaming-errors-behind-a-gateway-or-proxy) describes what the user sees then.

### Format mismatch with the upstream

Which format the client speaks determines what your gateway receives. The common failure mode is a mismatch between the format the client sends to your gateway and the format the upstream provider behind it accepts.

* When the client speaks the Amazon Bedrock or Google Cloud's Agent Platform format, Claude Code sends only the subset of its full capability set that those providers accept
* When the client speaks the Anthropic Messages format, Claude Code sends the full set, even if your gateway forwards to an Amazon Bedrock or Google Cloud's Agent Platform upstream

Bridging that difference is your gateway's job. [Feature pass-through](#feature-pass-through) describes what breaks when it doesn't.

If your upstream is Amazon Bedrock or Google Cloud's Agent Platform, you can avoid the bridging by exposing that provider's format instead. [Route to a cloud provider through a gateway](/docs/en/llm-gateway-connect#route-to-a-cloud-provider-through-a-gateway) shows the client configuration for that format.

#### Keep auto mode's server-side review when you forward to Amazon Bedrock

To keep auto mode's [server-side classifier review](/docs/en/permission-modes#server-side-classifier-review) when your gateway accepts the Anthropic Messages format and forwards to Amazon Bedrock, send the requests to Bedrock's [InvokeModel API](#api-formats) or [Mantle endpoint](/docs/en/amazon-bedrock#use-the-mantle-endpoint). The review isn't supported through the Converse API.

To ask for the review on InvokeModel, move the `anthropic-beta` header values that Amazon Bedrock accepts, including [the review's value](#beta-header-and-body-field-pairs), into the `anthropic_beta` body field as an array. Keep the `safeguards` field in the body.

## How the connection method changes client behavior

The way a developer connects to your gateway determines which model IDs, `anthropic-beta` values, and request fields Claude Code sends, and which defaults it applies. Your gateway sees one of three client behaviors:

* **Amazon Bedrock or Agent Platform format**: the developer sets `CLAUDE_CODE_USE_BEDROCK=1` with `ANTHROPIC_BEDROCK_BASE_URL`, or `CLAUDE_CODE_USE_VERTEX=1` with `ANTHROPIC_VERTEX_BASE_URL`, pointing at your gateway. Claude Code uses that provider's model IDs, request fields, and defaults.
* **Anthropic Messages format**: the developer sets `ANTHROPIC_BASE_URL` to your gateway. Claude Code treats the gateway as the Claude API and can't tell which upstream you forward to.
* **Claude apps gateway sign-in**: the developer signs in to a [Claude apps gateway](/docs/en/claude-apps-gateway). That gateway speaks the Anthropic Messages format but can route to any upstream, so Claude Code sends only the `anthropic-beta` values and model-capability assumptions that Amazon Bedrock and Agent Platform also accept.

### Requests and defaults by connection method

This table compares the three connection methods. It omits [Microsoft Foundry](/docs/en/microsoft-foundry) and [Claude Platform on AWS](/docs/en/claude-platform-on-aws), which Claude Code reaches through their own variables.

| Behavior | Amazon Bedrock or Agent Platform format | Anthropic Messages format | Claude apps gateway sign-in |
| :- | :- | :- | :- |
| Model IDs in requests by default | The provider's form, such as `us.anthropic.claude-opus-4-8` on Amazon Bedrock | Anthropic IDs, such as `claude-opus-4-8` | Anthropic IDs, or the provider's ID for a model that the gateway lists only by that ID. Before v2.1.354, Anthropic IDs |
| `anthropic-beta` values sent | The subset Amazon Bedrock and Agent Platform accept | The full set described under [feature pass-through](#feature-pass-through), unless the developer sets [`CLAUDE_CODE_DISABLE_EXPERIMENTAL_BETAS`](#disable-pre-release-capabilities) | The subset Amazon Bedrock and Agent Platform accept |
| Request fields for a model ID Claude Code doesn't recognize, such as a gateway alias | Thinking with a fixed budget rather than adaptive reasoning, and no effort or context management fields. Claude Code still sends [mid-conversation system messages](#feature-pass-through) | Everything current Claude models accept on the Claude API, including adaptive reasoning, effort, and context management, which an Amazon Bedrock or Agent Platform upstream can reject | Same as the Amazon Bedrock or Agent Platform format |
| One-hour [prompt cache TTL](/docs/en/prompt-caching#choose-the-ttl-yourself) when a developer opts in | Requested through the `ttl` field in `cache_control`, with no beta value | Requested through the `ttl` field plus an `extended-cache-ttl` value in `anthropic-beta`, which you must forward | Requested through the `ttl` field, with no beta value. See [One-hour prompt cache](/docs/en/claude-apps-gateway-config#one-hour-prompt-cache) |
| Model for background tasks, such as session titles, unless `ANTHROPIC_DEFAULT_HAIKU_MODEL` pins one | The default Sonnet model, or the main model once one is selected, as the [Amazon Bedrock](/docs/en/amazon-bedrock#4-pin-model-versions) and [Agent Platform](/docs/en/google-vertex-ai#5-pin-model-versions) pages describe | The main model, or the default Haiku model when `ANTHROPIC_API_KEY` or `apiKeyHelper` supplies an Anthropic Console key and `ANTHROPIC_AUTH_TOKEN` is unset | Haiku 4.5 if the gateway offers it and the [`availableModels`](/docs/en/settings-reference#availablemodels) and [`deniedModels`](/docs/en/settings-reference#deniedmodels) settings allow it, or else the newest Haiku that the gateway offers and those settings allow. With no such Haiku, the main model. From v2.1.295 through v2.1.353, Haiku 4.5 or else the main model |

For the features each connection supports and the telemetry it sends to Anthropic by default, see [Feature availability](/docs/en/feature-availability#availability-by-model-provider) and [Default behaviors by API provider](/docs/en/data-usage#default-behaviors-by-api-provider).

### Settings for unrecognized model IDs

Two client-side settings change what Claude Code assumes for a model ID it doesn't recognize, whichever connection method the developer uses:

* **Context window**: Claude Code assumes a 1M token context window by default since v2.1.323. To declare the real window, see [Correct the window for a gateway or custom model ID](/docs/en/model-config#correct-the-window-for-a-gateway-or-custom-model-id)
* **Capabilities**: to give a gateway alias the capabilities of the model behind it, map that model's Anthropic ID to your alias with a [`modelOverrides`](/docs/en/errors#unrecognized-model-id-on-a-request) entry in the settings you distribute. For where the `ANTHROPIC_DEFAULT_*_MODEL_SUPPORTED_CAPABILITIES` variables apply, see [feature pass-through](#feature-pass-through)

## Request headers

Have your gateway forward these request headers to the upstream provider unchanged:

* `anthropic-version` and `anthropic-beta`
* `anthropic-workspace-id`, when the upstream is the [Claude Platform on AWS](/docs/en/claude-platform-on-aws)
* `Authorization`, when your gateway authenticates to Anthropic with the developer's claude.ai login and not a key of its own
* `X-Amzn-Bedrock-*`, such as the [Guardrail headers](/docs/en/amazon-bedrock#aws-guardrails), when the upstream is the Amazon Bedrock Invoke API

The gateway can use the `x-claude-code-*` headers and the developer's gateway credential for routing, attribution, and tracing without forwarding them.

Claude Code includes these headers on API requests:

| Header | Description |
| :- | :- |
| `Authorization`, `x-api-key` | The developer's gateway credential, in one or both headers depending on which [credential variable](/docs/en/llm-gateway-connect#set-the-credential-variable) they set. With [company sign-in](/docs/en/llm-gateway-rollout#set-up-sign-in-with-company-accounts), `Authorization` carries that sign-in's token. With a claude.ai login and no gateway credential or company sign-in, `Authorization` carries the login's token |
| `anthropic-version` | API version, currently `2023-06-01`. Amazon Bedrock- and Google Cloud's Agent Platform-format requests also carry the `anthropic_version` body field, whose value is the provider dialect string, not this header's value |
| `anthropic-beta` | Comma-separated capability values for the request. Forward the header verbatim; don't allowlist individual values, because the set changes with Claude Code releases. When the developer authenticates with a claude.ai login, this header also carries an OAuth capability that the upstream requires, and stripping it fails those requests with `401` |
| `x-claude-code-session-id` | A unique identifier for the current Claude Code session. Use it to aggregate all requests from one session without parsing request bodies |
| `x-claude-code-agent-id` | Identifier of the [subagent](/docs/en/sub-agents) that issued the request, present only on requests from an agent Claude Code spawned inside the session. Use it with the session ID to attribute cost to parallel agents |
| `x-claude-code-parent-agent-id` | Identifier of the agent that spawned the requesting agent, present only for nested agents |

Subagent IDs are generated fresh each time Claude Code spawns a subagent. Teammate agents, the named members of an [agent team](/docs/en/agent-teams), reuse a stable name-based ID across reconnections.

If your developers set `ANTHROPIC_CUSTOM_HEADERS`, those headers appear on requests as well. With [company sign-in](/docs/en/llm-gateway-rollout#set-up-sign-in-with-company-accounts), Claude Code drops a custom `Authorization` or `x-api-key` header.

### Gateway hint headers

Claude Code can also send routing hints: per-request facts a gateway or router can use to schedule, cache, or attribute a request. Requires Claude Code v2.1.273 or later.

Whether a request carries them depends on where Claude Code sends it:

* Direct connection to the Anthropic API: sent by default
* Custom base URL: off by default, because a proxy that rejects unknown headers would fail the request. To receive them, set [`CLAUDE_CODE_GATEWAY_HINT_HEADERS=1`](/docs/en/env-vars) for your developers, for example in the `env` block of [managed settings](/docs/en/managed-settings)
* Any other backend, including Amazon Bedrock, Google Cloud's Agent Platform, Microsoft Foundry, and Claude Platform on AWS: sent only when `CLAUDE_CODE_GATEWAY_HINT_HEADERS=1` is set

Setting `CLAUDE_CODE_GATEWAY_HINT_HEADERS` to `0` stops the headers on every connection.

The headers exclude prompt text and file contents. Every value is printable ASCII.

| Header | Description |
| :- | :- |
| `x-claude-code-request-class` | What kind of request this is: `main` for a turn of the main conversation, `subagent` for a turn of a [subagent](/docs/en/sub-agents), `workflow` for an agent running inside a workflow, `compaction` for the summarization request that compacts a conversation, or `auxiliary` for side requests such as session titles, classifiers, and summaries. Sent on every request |
| `x-claude-code-agent-type` | The kind of subagent that issued the request: a built-in agent type name such as `Explore`, `Plan`, or `general-purpose`, or `custom` for a user-defined agent, `teammate` for an [agent team](/docs/en/agent-teams) member running in the lead's process, or `fork` for a [fork](/docs/en/sub-agents#fork-the-current-conversation). Present only on a subagent's own turns; a subagent's compaction or side requests keep the agent ID but carry no type. A user-chosen agent name is never sent |
| `x-claude-code-compaction` | Present on the request that summarizes the conversation during a [compaction](/docs/en/prompt-caching#compacting-the-conversation). The value says what triggered it: `auto` when the conversation approached the [auto-compact window](/docs/en/model-config#context-window-and-auto-compaction), `manual` for `/compact`, or `reactive` when the API rejected a request as too long. The value is also `auto` for [idle compaction](/docs/en/settings-reference#idlecompaction) in an interactive terminal session. Absent on every other request, including one that writes a summary in the background before a compaction |
| `x-claude-code-context-compacted` | Present once, on the first main-conversation request after a compaction, with the same values as `x-claude-code-compaction`. The conversation prefix before this request is no longer used, so a cache keyed on it can be dropped |
| `x-claude-code-prev-tool-durations` | Measured run time of the tool calls whose results this request carries, as `<name>=<ms>;<name>=<ms>`, for example `Bash=742;Read=9`. Sent on the next request of the same conversation after a batch of tool calls, from the main session or a subagent |
| `x-claude-code-prompt-id` | Random UUID that identifies the user prompt a request serves. Requests serving one prompt share the value, including the turns of subagents that prompt started. Requests not attributed to a prompt omit it. Use it to group a session's requests by prompt. Requires Claude Code v2.1.283 or later |

Before parsing `x-claude-code-prev-tool-durations`, check how Claude Code builds the value and what it leaves out:

* Entries: one per tool call that ran, in the order its result was collected, in whole milliseconds
* Cap: Claude Code sends at most 32 entries and 4 KB, keeping the first entries
* Parsing: split on `;`, then on `=`, and percent-decode each name
* Absence: compaction calls, side requests, and the first request of a new prompt never carry it. Don't read a missing header as a turn that ran no tools
* Times: each one excludes permission prompts and hooks, and parallel tool calls each report their own time, so the entries don't add up to the gap between requests

### Managed settings checksum header

The `x-claude-code-managed-settings-checksum` header is a `sha256:` hash of the managed settings a session loaded. Use it to find machines with out-of-date settings. Requires Claude Code v2.1.327 or later.

To receive the header at a custom `ANTHROPIC_BASE_URL` or at the proxy in front of a Claude apps gateway, set [`CLAUDE_CODE_GATEWAY_HINT_HEADERS=1`](#gateway-hint-headers) in an [admin source of managed settings](/docs/en/managed-settings#how-claude-code-combines-managed-sources).

To control which host receives the hash when you use a custom base URL, set both variables in the same managed settings file or MDM profile:

```json managed-settings.json theme={null}
{
  "env": {
    "ANTHROPIC_BASE_URL": "https://llm-gateway.example.com",
    "CLAUDE_CODE_GATEWAY_HINT_HEADERS": "1"
  }
}
```

Treat the hash as sensitive, like the [`managed_settings.resolved_sha256`](/docs/en/monitoring-usage#managed-settings-resolved-event) attribute, and don't use it as a security control.

### Forward as open lists

Treat the headers and body fields as open lists, not closed ones. Claude Code gains capabilities over releases, and they arrive as new `anthropic-beta` values, new request body fields, and occasionally new `anthropic-*` or `x-claude-code-*` headers.

When forwarding to an Anthropic-format upstream, pass `anthropic-*` request headers and request body fields through unchanged rather than allowlisting the ones you see today. A gateway pinned to an observed list strips the next capability's header or field and breaks it on the release that introduces it.

The exception is a non-Anthropic upstream such as Amazon Bedrock or Google Cloud's Agent Platform, where bridging the schema difference is the gateway's job; see [feature pass-through](#feature-pass-through).

## Response headers

Claude Code reads these response headers to detect stalled streams, to decide whether and when to retry, and to show usage limits. The table lists what to return for each. Also forward error response bodies unmodified, so Claude Code's [capability-rejection recovery](#automatic-retry-and-error-forwarding) can match the upstream's error wording.

| Header | What to return and why |
| :- | :- |
| `content-type` | Return `text/event-stream` on streamed Anthropic Messages-format responses, and `application/vnd.amazon.eventstream`, unmodified, on Amazon Bedrock-format responses, where [a different type fails the request](/docs/en/amazon-bedrock#streaming-errors-behind-a-gateway-or-proxy) |
| `retry-after` | Return integer seconds rather than an HTTP date. Claude Code waits at least that long before the next [automatic retry](/docs/en/errors#automatic-retries), and outside [`CLAUDE_CODE_RETRY_WATCHDOG`](/docs/en/env-vars) sessions a value above 60 stops the retries and shows the error at once |
| `x-should-retry` | Pass the upstream's value through unchanged. Claude Code reads this header as one input when deciding whether to retry a failed request: `true` marks the response retryable and `false` marks it not retryable. For retry counts, backoff, and which failures Claude Code retries, see [automatic retries](/docs/en/errors#automatic-retries) |
| `anthropic-ratelimit-unified-*` | Forward the upstream's values unchanged on every response. Claude Code reads them on successful responses to show usage against plan limits to developers signed in with claude.ai, and on a `429` to tell a plan limit or spend cap from a temporary throttle; see [usage limits](/docs/en/errors#usage-limits) |

## System prompt attribution block

Claude Code prepends a short attribution block to the system prompt containing the client name and version and a fingerprint derived from the conversation. The `api.anthropic.com` endpoint strips the block before processing when it arrives unchanged as the first system block, so it doesn't affect first-party prompt caching.

To keep the block out of the prompt on `api.anthropic.com` without losing other system content, follow these rules:

* If your gateway adds or moves another system block ahead of the attribution block, the model sees the attribution block and it becomes part of the prompt cache key. Forward the `system` array exactly as received, keeping the block first.
* Keep the block in its own array entry, and don't convert `system` to a single string. The endpoint treats a merged block that starts with the attribution header as attribution in its entirety and drops everything merged into it, including the rest of the system prompt.
* If your gateway must reshape system content, set [`CLAUDE_CODE_ATTRIBUTION_HEADER=0`](/docs/en/env-vars) so the Claude Code CLI omits the block. Anthropic and the cloud providers' Claude endpoints read the block for attribution, so omit it at the client rather than stripping or moving it in the gateway.

`CLAUDE_CODE_ATTRIBUTION_HEADER` exists for gateway and third-party caching compatibility, not as a privacy control: on a direct connection the full request already goes to the Anthropic API either way.

When both of these conditions are true, Claude Code keeps the block on [auto mode](/docs/en/permission-modes#eliminate-prompts-with-auto-mode) classifier requests even when you set the variable to `0`:

* The requests go to `api.anthropic.com`, with `ANTHROPIC_BASE_URL` unset or naming that host and no third-party provider selected.
* The active credential isn't an [Anthropic profile or federation credential](/docs/en/authentication#anthropic-profiles-and-federation-credentials).

## Feature pass-through

Claude Code treats an `ANTHROPIC_BASE_URL` gateway as an Anthropic-format endpoint and sends it the beta headers and request body fields it sends to `api.anthropic.com`, except a small set of diagnostics and defaults reserved for direct connections, such as the fine-grained tool streaming default covered below. That set varies by release, so don't depend on its contents.

Fine-grained tool streaming is one of the direct-connection defaults: it is off by default whenever requests route through a custom base URL, and a gateway receives it when developers set [`CLAUDE_CODE_ENABLE_FINE_GRAINED_TOOL_STREAMING=1`](/docs/en/env-vars).

### Beta header and body field pairs

Capabilities that add body fields pair them with a beta header, and the pair travels together. A gateway that strips the header while passing the body, or forwards an Anthropic-format body to an upstream with a different schema, produces `400` errors.

A gateway that rewrites or redacts request bodies for content inspection breaks the pairing the same way stripping does, so inspect without modifying. The table notes where a feature deviates from the pairing.

| Feature | Header and body pair | Symptom when broken | Remediation |
| :- | :- | :- | :- |
| [Adaptive reasoning](/docs/en/model-config#adjust-effort-level) | No beta header. Claude Code sends `thinking: {"type": "adaptive"}` for Claude Opus 4.6, Claude Sonnet 4.6, Claude Haiku 5.5, Claude Fable 5, and later models, and treats model names it doesn't recognize, such as gateway aliases, as current models that receive the field | `400` naming the `thinking` field or the `adaptive` tag when the upstream model build doesn't accept it | Upgrade the upstream. On Opus 4.6 and Sonnet 4.6, developers can set `CLAUDE_CODE_DISABLE_ADAPTIVE_THINKING=1` instead |
| [Context management](https://platform.claude.com/docs/en/build-with-claude/context-editing) | Context management beta header pairs with the `context_management` body field | `400` with `Extra inputs are not permitted`. Common when a gateway accepts Anthropic-format requests but forwards them to Amazon Bedrock. On v2.1.304 or later, Claude Code [retries on its own without the pair](#automatic-retry-and-error-forwarding) | Forward both, or [`CLAUDE_CODE_DISABLE_EXPERIMENTAL_BETAS=1`](#disable-pre-release-capabilities) |
| [Extended context](https://platform.claude.com/docs/en/build-with-claude/context-windows#context-window-sizes-by-model) and [interleaved thinking](https://platform.claude.com/docs/en/build-with-claude/extended-thinking#interleaved-thinking) | Beta headers only, no body field | Silently unavailable when the header is stripped; the upstream never sees the capability request | Forward `anthropic-beta` verbatim |
| Beta [tool fields](https://platform.claude.com/docs/en/agents-and-tools/tool-use/overview) | Tool-related beta headers pair with tool schema fields such as `strict` and `defer_loading` | `400` naming the unrecognized tool schema field when the body passes through without its header. For `defer_loading`, see [Retry without tool search](#retry-without-tool-search) | Forward both, or [`CLAUDE_CODE_DISABLE_EXPERIMENTAL_BETAS=1`](#disable-pre-release-capabilities) |
| [Effort](https://platform.claude.com/docs/en/build-with-claude/effort) and [structured outputs](https://platform.claude.com/docs/en/build-with-claude/structured-outputs) | The `output_config` body field carries effort, structured-output format, and task budget settings; each pairs with its own beta header | `400` naming `output_config`, often `Extra inputs are not permitted`, on Amazon Bedrock and Google Cloud's Agent Platform upstreams | Forward the field and its headers together, or have developers set [`CLAUDE_CODE_DISABLE_EXPERIMENTAL_BETAS=1`](#disable-pre-release-capabilities), which removes the format and task budget settings but not effort. To remove only the format, they can set [`CLAUDE_CODE_DISABLE_STRUCTURED_OUTPUTS=1`](/docs/en/env-vars) instead, which requires v2.1.288 or later |
| Mid-conversation system messages | No beta header. Claude Code sends some reminder and attachment text as `role: "system"` entries in `messages` for Claude Opus 4.8, models released after it, and unrecognized model IDs | `400` such as `Unexpected role "system"` | Claude Code [retries without system messages](#automatic-retry-and-error-forwarding). To stop system messages on an alias of a model released before Claude Opus 4.8, add a [`modelOverrides` entry](#settings-for-unrecognized-model-ids) to the settings you distribute |
| [Effort set per turn](/docs/en/prompt-caching#changing-effort-level) | On models such as Opus 5.5, Sonnet 5.5, Haiku 5.5, Fable 5.2, and Fable 5.1, a beta header pairs with `output_config.effort` on `role: "system"` entries. An entry is a system message or one with empty content | `400` with `messages.N: system content must contain at least one block` when your gateway strips the field from an empty entry | Forward both, or set [`CLAUDE_CODE_DISABLE_EXPERIMENTAL_BETAS=1`](#disable-pre-release-capabilities), for example in the `env` block of [managed settings](/docs/en/managed-settings), to stop the field and the empty entries |
| [Server-side classifier review](/docs/en/permission-modes#server-side-classifier-review) in auto mode | The `anthropic-beta` value that asks for the review, currently `dangerous-tool-use-2026-09-03`, pairs with the `safeguards` body field. The review comes back in the response's `safeguard_results` field | Claude Code can fall back to its own classifier requests when the pair or results are removed, tool-use IDs are rewritten, or a `400` names the value or field. [That fallback ends on February 16, 2027](/docs/en/auto-mode-classifier-billing#when-the-fallback-ends), in Claude Code v2.1.345 or later. From v2.1.319, `ANTHROPIC_BASE_URL` sessions with [feature-flag fetching](/docs/en/env-vars#features-that-need-feature-flag-fetching) turned off by a variable can already have no fallback. Cut-short or unreadable responses end in [denials with no verdict](/docs/en/errors#the-server-returned-no-safety-verdict) | Forward the header and the field unchanged. If your gateway allows `anthropic-beta` values by name, allow that value and still forward the field. Return responses and streaming events unchanged, including `safeguard_results` and tool-use IDs |
| [Prompt caching](/docs/en/prompt-caching) | No beta pairing. Claude Code attaches `cache_control` markers to `system` blocks and to `messages` entries, including `role: "system"` entries appended mid-conversation | No error: the conversation bills as uncached input on every turn, visible as high `input_tokens` with little or no cache activity in `usage` | Forward `cache_control` unchanged wherever it appears, and don't convert block-form `system` or message content to plain strings |
| [Token counting](https://platform.claude.com/docs/en/build-with-claude/token-counting) | No beta pairing; uses the `count_tokens` endpoint | No error: Claude Code falls back to a character-based estimate, so `/context` shows approximate counts. On a Claude apps gateway, Claude Code can [send a billed request to get the count](#optional-endpoints-and-startup-traffic) instead | Expose the endpoint for exact token counts |

The `ANTHROPIC_DEFAULT_*_MODEL_SUPPORTED_CAPABILITIES` [variables](/docs/en/model-config) declare model capabilities only in the provider configurations: `CLAUDE_CODE_USE_BEDROCK`, `CLAUDE_CODE_USE_VERTEX`, `CLAUDE_CODE_USE_FOUNDRY`, and [`CLAUDE_CODE_USE_MANTLE`](/docs/en/amazon-bedrock#use-the-mantle-endpoint). They have no effect behind an `ANTHROPIC_BASE_URL` gateway.

### Automatic retry and error forwarding

When the upstream rejects one of these capabilities, Claude Code can retry the request on its own with the rejected part removed or changed:

* When a `400` says the `thinking.type` value `enabled` or `adaptive` isn't supported, Claude Code retries once with the other type and keeps the `thinking` field. Later requests to that model keep the switched type until Claude Code exits. Before v2.1.121, Claude Code didn't retry, so [`thinking.type.enabled is not supported`](/docs/en/errors#thinking-type-enabled-is-not-supported-for-this-model) reached the developer
* When the upstream rejects a `role: "system"` entry inside the `messages` array, Claude Code moves the mid-conversation system text into user messages and retries once. After a successful retry, later requests in the conversation keep that text in user messages until the developer runs the `/clear` command or the conversation compacts
* When the upstream rejects only the `cache_control` marker on a mid-conversation system message, Claude Code keeps the system messages and retries once with the marker moved. The marker goes on the last entry in `messages` that isn't a system message, in that retry and in later requests until Claude Code exits
* When the upstream rejects a [thinking signature](https://platform.claude.com/docs/en/build-with-claude/extended-thinking), including with a `400` whose message says the block is `bound to a different conversation`, Claude Code removes earlier thinking blocks from the request, retries, and keeps them out of every later request. New responses still include thinking
* When the gateway or its upstream rejects the [advisor tool](/docs/en/advisor) entry in `tools` as an unrecognized tool type, Claude Code retries once without that entry and its `anthropic-beta` value. [Later requests](#how-long-a-rejected-beta-value-stays-out) omit them. Claude Code recognizes this rejection by a `400` or `422` response whose message names the tool type after `Input tag`, such as `Input tag 'advisor_20260301'`. Before v2.1.280, Claude Code didn't retry this rejection
* When the upstream rejects `output_config.effort` or its `anthropic-beta` value, the gateway sees the request once more without them. [Later requests](#how-long-a-rejected-beta-value-stays-out) omit them. Your gateway needs no change if it forwards the upstream's `400` unmodified and the message:
  * Names `output_config.effort` alongside `Extra inputs are not permitted`
  * Says the model doesn't support the effort parameter
  * Starts with `Unexpected value(s)` and lists `effort-2025-11-24` for the `anthropic-beta` header. Requires v2.1.310 or later. Developers whose [`ANTHROPIC_BETAS`](/docs/en/env-vars) lists the value keep sending it and getting the `400`, so have them remove that entry
* When the upstream rejects the `context_management` field or its `anthropic-beta` value, the gateway sees the request once more without them. [Later requests](#how-long-a-rejected-beta-value-stays-out) omit them. Claude Code recognizes this rejection by its message, for example one containing `context_management: Extra inputs are not permitted`. Before v2.1.304, Claude Code didn't retry this rejection
* When a `400` rejects another `anthropic-beta` value by name, the gateway sees the request once more without it if [the retry covers that value](#retry-without-a-rejected-beta-value)
* When the upstream rejects a beta tool field other than `defer_loading`, such as `strict`, the `400` reaches the developer. Before it does, the gateway can see the request again [without the tool search fields](#retry-without-tool-search). To stop sending such fields, have developers set [`CLAUDE_CODE_DISABLE_EXPERIMENTAL_BETAS=1`](#disable-pre-release-capabilities)

The `bound to a different conversation` rejection comes from the API's [preserved thinking](https://platform.claude.com/docs/en/build-with-claude/preserved-thinking) check, which fails when `system`, `tools`, or earlier `messages` content differs from the request that produced the thinking. A gateway that rewrites any of that content can cause the rejection itself; [Libraries, proxies, and gateways](https://platform.claude.com/docs/en/build-with-claude/preserved-thinking#libraries-proxies-gateways) covers what to pass through unchanged.

Most of this retry logic matches on the upstream's error wording, so forward error response bodies unmodified. A gateway that wraps upstream errors in its own envelope breaks the recovery path, even when it preserves the status code, unless the envelope's message carries a stable `capability_rejected:` token. [Claude apps gateway substitutes those tokens for cloud providers' error wording](/docs/en/claude-apps-gateway-config#upstream-error-messages), for example `capability_rejected: prompt_too_long`.

#### Retry unchanged, then without earlier thinking

If Claude Code doesn't recognize the error body of your gateway's `400` or `422`, it can retry a request that carried `thinking` or `redacted_thinking` blocks from earlier turns. Claude Code retries once in case the error was transient, and once to test whether your gateway rewrote the upstream's error body for a rejected thinking signature.

Look for the two retries in your gateway's log:

1. The same body again
2. The same body without those blocks, sent only if your gateway answers the first retry with another `400` or `422` that Claude Code doesn't recognize

The following table shows what Claude Code does after your gateway accepts or rejects the retries, and what you do:

| Your gateway | What follows | What you do |
| :- | :- | :- |
| Accepts the first retry | Later requests still carry those blocks | Nothing |
| Rejects the first retry, then accepts the second | Later requests omit those blocks too | Nothing, unless your gateway rewrites the upstream's error bodies. Then forward them unmodified, or put `capability_rejected: thinking_signature` in the rewritten message when the upstream rejects a thinking signature. Claude Code then recognizes the rejection and sends [a single retry without the blocks](#automatic-retry-and-error-forwarding). |
| Rejects both retries | Another retry of the same request can follow, such as the [retry without tool search](#retry-without-tool-search). If none does, the developer sees the original error, followed by `If other sessions work and this one keeps failing, start a new session`. Later requests carry those blocks again. | If your gateway rewrites the upstream's error bodies, forward them unmodified, so that Claude Code can recognize the error. Otherwise, nothing. |

To disable both retries, for example because your gateway rejects requests itself under a content policy, have developers set [`CLAUDE_CODE_DISABLE_REPLAYED_THINKING_PROBE`](/docs/en/env-vars) to `1`, which requires Claude Code v2.1.334 or later. With the retries disabled, a conversation that the second retry would have recovered keeps failing until the developer starts a new session.

#### Retry without a rejected beta value

When a `400` rejects by name an `anthropic-beta` value that this retry covers, the gateway sees the request once more without it. [Later requests](#how-long-a-rejected-beta-value-stays-out) omit the value. Most values it covers require v2.1.314 or later.

Your gateway needs no change if the message of the `400` it returns carries the value in either of these forms:

* **The API's sentence**: the `Unexpected value(s)` sentence that lists the value for the `anthropic-beta` header
* **A `beta_header:` token**: `capability_rejected: beta_header:` followed by the value, a [`capability_rejected:` token](#automatic-retry-and-error-forwarding)

The retry doesn't cover cases such as a value with its own retry, a value Claude Code doesn't recognize, or a message that names no value:

* **A value with its own retry, such as advisor or tool search**: the gateway sees [that capability's own retry](#automatic-retry-and-error-forwarding) instead
* **A value Claude Code doesn't recognize**: a value that a developer set through `ANTHROPIC_BETAS` stays on each request, so the developer's requests keep failing with the `400`. Have the developer remove the entry
* **A bare `invalid beta flag`**: Claude Code guesses which value the upstream rejected. If the request carried a value it guesses at, the gateway sees the request again without that value. If the `400` still reaches the developer, have your gateway name the rejected value in one of those forms

#### How long a rejected beta value stays out

| Upstream rejected | Requests that omit it | Until |
| :- | :- | :- |
| The advisor tool type, or the advisor's `anthropic-beta` value | Requests to the same base URL. `/advisor` is unavailable | Claude Code exits |
| `output_config.effort` or its `anthropic-beta` value | Requests for the same model | Claude Code exits |
| `context_management` or another `anthropic-beta` value the [retry by name](#retry-without-a-rejected-beta-value) covers | Requests in the same conversation | The conversation ends or Claude Code rebuilds its prompt, such as when the main conversation compacts |
| `context_management` or another value that retry covers, when the error message opens with the API's own sentence for the rejection, such as `Unexpected value(s)`, or carries a `beta_header:` token | Also new conversations on the model the rejected request named, including after `/clear` | Claude Code exits |

#### Retry without tool search

On v2.1.305 or later, Claude Code resends a request without [`defer_loading` fields and `tool_reference` blocks](/docs/en/mcp#tool-search-through-a-gateway) after a `400` or `422` that names tool search or whose cause it doesn't recognize. After a successful retry, later requests in that conversation omit them too.

The developer's requests keep working without any change on the gateway, with their MCP tools loaded upfront. When Claude Code tries tool search again, the gateway can see another rejected request followed by its retry. For tool search itself, Claude Code expects the gateway to forward the `defer_loading` fields and `tool_reference` blocks with their `anthropic-beta` value.

### `fallback_check` in `metadata.user_id`

Claude Code adds `"fallback_check":1` to the JSON string in `metadata.user_id` on some of its own classifier requests, when [auto mode's server-side checks](/docs/en/permission-modes#server-side-classifier-review) don't reach a session. Don't reject a request that has the key: after some rejections, Claude Code denies the action the request was checking.

Where [the API has stopped accepting these requests from an organization](/docs/en/auto-mode-classifier-billing#stop-approval-prompts-behind-a-gateway), it returns a `400` whose `error.details.error_code` is `auto_mode_gateway_check_retired`. If your gateway rewrites errors, keep the `400` status and keep `auto_mode_gateway_check_retired` in `error.details.error_code` or the error message.

### `cc_entrypoint` in `metadata.user_id`

Claude Code can add a `cc_entrypoint` key to the JSON string in `metadata.user_id` on requests through a gateway. Its value is the client name from the [system prompt attribution block](#system-prompt-attribution-block), such as `cli` or `sdk-ts`. Requests succeed without the key. To pass the name on to the upstream, forward `metadata.user_id` unchanged. Requires Claude Code v2.1.346 or later.

When Claude Code runs with `CLAUDE_CODE_ATTRIBUTION_HEADER=0`, it omits the key along with the attribution block.

### Disable pre-release capabilities

When your gateway or its upstream rejects pre-release `anthropic-beta` values or the body fields that pair with them, and you can't forward both halves, have developers set `CLAUDE_CODE_DISABLE_EXPERIMENTAL_BETAS=1`. With the variable set, Claude Code stops sending pre-release capabilities and the `anthropic-beta` values that pair with them, including:

* Context management and its `context_management` body field
* The beta tool schema fields, such as `strict` and `defer_loading`. The standard `name`, `description`, `input_schema`, and `cache_control` tool fields stay
* The structured-output `output_config.format` field. Requires Claude Code v2.1.287 or later
* The `output_config.task_budget` field
* [MCP tool search](/docs/en/mcp#scale-with-mcp-tool-search), so every MCP tool loads upfront, except where [tool search stays on](/docs/en/mcp#configure-tool-search)

The variable doesn't strip every `anthropic-beta` value. What it leaves in place includes:

* The `anthropic-beta` values for extended context, interleaved thinking, and effort, which cloud providers also accept
* The top-level `output_config.effort` field. [Automatic retry and error forwarding](#automatic-retry-and-error-forwarding) covers an upstream that rejects it
* The adaptive reasoning `thinking` field, which has no beta header
* The `role: "system"` entries that carry [mid-conversation system messages](#feature-pass-through)
* The `anthropic-beta` value and `safeguards` field for auto mode's [server-side classifier review](/docs/en/permission-modes#server-side-classifier-review), in sessions where that review stays on, such as when `/status` shows **Auto mode server** as `Enabled`
* The OAuth `anthropic-beta` value that subscription authentication requires
* Header values and body fields developers add themselves through [`ANTHROPIC_BETAS`](/docs/en/env-vars) or [`CLAUDE_CODE_EXTRA_BODY`](/docs/en/env-vars)

When a host platform that embeds Claude Code sets [`CLAUDE_CODE_PROVIDER_MANAGED_BY_HOST`](/docs/en/env-vars), `CLAUDE_CODE_DISABLE_EXPERIMENTAL_BETAS` doesn't stop auto mode sessions on Amazon Bedrock, Google Cloud's Agent Platform, Microsoft Foundry, or a [Claude apps gateway](/docs/en/claude-apps-gateway) from asking the server for [classifier review](/docs/en/permission-modes#server-side-classifier-review). That review adds an `anthropic-beta` value and a `safeguards` request field.

On Claude Code v2.1.227 or later, your organization can keep [MCP tool search](/docs/en/mcp#scale-with-mcp-tool-search) on under this variable through [managed settings](/docs/en/managed-settings). What Claude Code sends with that override in place depends on how you connect:

* On a direct connection without the HIPAA configuration, or through a gateway set with `ANTHROPIC_BASE_URL`, Claude Code keeps sending the tool-search beta header, `defer_loading` tool fields, and `tool_reference` blocks
* On a cloud provider, or signed in through a [Claude apps gateway](/docs/en/claude-apps-gateway), the override has no effect
* In a session that [gets the HIPAA configuration](/docs/en/hipaa-setup#check-how-developers-sign-in-and-connect), the override has no effect and tool search stays off

## Debug auto mode checks

If developers behind your gateway see messages such as [`this session isn't eligible`](/docs/en/auto-mode-classifier-billing) or [`Auto mode can't check actions in this session`](/docs/en/auto-mode-classifier-billing#stop-approval-prompts-behind-a-gateway), check whether auto mode's [server-side checks](/docs/en/permission-modes#server-side-classifier-review) reach them. To test Claude Desktop on a third-party provider, follow [Test Auto mode checks on one device](https://claude.com/docs/third-party/claude-desktop/gateway#test-auto-mode-checks-on-one-device).

To test a session, use Claude Code v2.1.345 or later in an affected developer's usual shell. Earlier versions can miss a gateway that changes tool-use IDs. Run `claude --permission-mode auto` through the gateway. Read the **Auto mode server** row in `/status` before the first prompt. Then ask Claude to run a shell command, and read the row again after the reply.

The two values tell you what to check next:

* **`Enabled` both times, and the command ran**: your gateway is returning [`safeguard_results`](#beta-header-and-body-field-pairs). To check tool-use IDs too, [compare a logged request](#compare-a-logged-auto-mode-request). This test covers streamed responses only, so check your gateway's handling of non-streaming responses for the same fields.
* **`Enabled` both times, but the session shows `auto mode's check had no usable answer` or [`gave no verdict`](/docs/en/errors#the-server-returned-no-safety-verdict)**: check for timeouts or buffering that cut responses short. Then check anything that rewrites the response body. For causes outside the gateway, such as a hook, see the linked entry.
* **`not offered here` in the value**: the checks aren't available to this session, so contact support.
* **`not offered for this model` in the value**: the session runs on an older Amazon Bedrock model, so switch to a model or inference profile that [auto mode supports](/docs/en/permission-modes#eliminate-prompts-with-auto-mode).
* **`Disabled` as soon as the session starts**: Claude Code sends requests without the checks. For the session you're testing, remove [`CLAUDE_CODE_AUTO_MODE_SERVER=0`](/docs/en/env-vars) from settings files and the shell. If your gateway accepts beta features, remove [`CLAUDE_CODE_DISABLE_EXPERIMENTAL_BETAS=1`](#disable-pre-release-capabilities) too.

  If your `ANTHROPIC_BASE_URL` gateway needs `CLAUDE_CODE_DISABLE_EXPERIMENTAL_BETAS=1`, keep it and set `CLAUDE_CODE_AUTO_MODE_SERVER=1` in the shell or user settings. If managed settings set `CLAUDE_CODE_DISABLE_EXPERIMENTAL_BETAS`, set `CLAUDE_CODE_AUTO_MODE_SERVER=1` there too.
* **A change to `Disabled` or `Not reaching this session` after Claude replies**: [compare a logged request](#compare-a-logged-auto-mode-request). If you see a **Proxy** row in `/status` and [that proxy](/docs/en/network-config#proxy-configuration) inspects HTTPS traffic, it can drop fields the checks need. Ask its owner to make the same comparison on both sides of the proxy.

After each change, restart Claude Code and check again.

Fix what you find before [February 16, 2027, when Claude Code's own classifier requests end](/docs/en/auto-mode-classifier-billing#when-the-fallback-ends).

### Compare a logged auto mode request

To find which header value or field your gateway removes or changes, use its logs from the [session you tested](#debug-auto-mode-checks). Find the first request that reached the gateway with a `safeguards` field, because a session can stop sending that field after a failure.

Compare that request and its response on both sides of the gateway, and [pass through](#beta-header-and-body-field-pairs) any of these that are missing or have a different value:

* The `safeguards` field and the `dangerous-tool-use-2026-09-03` beta value in the request
* `delta.safeguard_results` in a streaming response's final `message_delta` event
* `safeguard_results` at the top level of a non-streaming response
* The `tool_use` IDs in the response. Check these first if developers see `Auto mode couldn't check this action`.

If the upstream's response has no `safeguard_results` field, check that the route ends at a Claude model in a [format the upstream accepts](#format-mismatch-with-the-upstream). The checks also might not [have reached that platform yet](/docs/en/auto-mode-classifier-billing#why-the-notice-appears).

If developers see `Request too large` or another size error, check your request size limits, because requests with `safeguards` can be up to about 1 MB larger.

### Update Claude Code for custom model names

To keep the checks working when a gateway or Microsoft Foundry model name contains the ID of an older model than it serves, use Claude Code v2.1.348 or later. With a name like that, checks on versions before v2.1.347 can fail for tool calls that a [hook](/docs/en/hooks) changed and for work that a [subagent](/docs/en/sub-agents) returns. Skip v2.1.347, which can fail behind some gateways.

## Model discovery

When `ANTHROPIC_BASE_URL` points at a gateway that exposes the Anthropic Messages format, Claude Code can query the gateway's `/v1/models` endpoint at startup and add the returned models to the `/model` picker. If you or your administrator set `replaceBuiltInOptions` in a [`modelPicker`](/docs/en/settings-reference#modelpicker) lineup, Claude Code hides the discovered models from the picker.

Developers enable it by setting [`CLAUDE_CODE_ENABLE_GATEWAY_MODEL_DISCOVERY=1`](/docs/en/env-vars), in their own environment or through managed settings. Discovery is off by default so that gateways backed by a shared API key don't surface every model the key can access to every user.

### When discovery runs

Discovery applies only to the Anthropic Messages format. It doesn't run when:

* Any `CLAUDE_CODE_USE_*` provider variable is set, even if `ANTHROPIC_BASE_URL` is also set
* `ANTHROPIC_BASE_URL` is unset or points at `api.anthropic.com`

Discovery still runs when [nonessential traffic is turned off](/docs/en/llm-gateway-connect#turn-off-traffic-outside-the-gateway-path), because the request goes only to your gateway.

### Request and response

The request is `GET /v1/models?limit=1000` with a timeout of 3 seconds by default, and any redirect is treated as failure so the credential can't leak to a redirect target. A gateway that responds slower than the timeout, or one that redirects `/v1/models`, even `http` to `https`, fails discovery silently; serve the endpoint directly at the configured base URL.

To give a slow gateway longer, set [`CLAUDE_CODE_GATEWAY_MODEL_DISCOVERY_TIMEOUT_MS`](/docs/en/env-vars#variables). The variable requires Claude Code v2.1.269 or later.

Claude Code sends the discovery request with both credential headers below and omits a header whose value doesn't resolve. Sending both headers requires Claude Code v2.1.248 or later. Earlier versions send only `Authorization` when `ANTHROPIC_AUTH_TOKEN` is set and only `x-api-key` otherwise.

* `Authorization`: `ANTHROPIC_AUTH_TOKEN` as a bearer token, otherwise the [`apiKeyHelper`](/docs/en/llm-gateway-connect#rotate-credentials-with-apikeyhelper) value as a bearer token. With [company sign-in](/docs/en/llm-gateway-rollout#set-up-sign-in-with-company-accounts), the sign-in's token instead.
* `x-api-key`: the API key Claude Code resolved, such as `ANTHROPIC_API_KEY`. When a helper value is the only credential, this header carries it too, so the value arrives in both headers. With company sign-in, Claude Code omits this header.

Claude Code also sends any headers from `ANTHROPIC_CUSTOM_HEADERS`. When a custom header has a non-empty value, Claude Code sends it in place of a built-in header of the same name, matching names case-insensitively. With company sign-in, it drops a custom `Authorization` or `x-api-key` header.

When neither credential header's value resolves, Claude Code skips discovery and writes a `[gatewayDiscovery] skipped` line to the debug log of a `claude --debug` session. If you supply a credential only through `ANTHROPIC_CUSTOM_HEADERS`, Claude Code still skips discovery.

Claude Code reads `id`, the optional `display_name`, and the optional `description` from each entry in the response's `data` array:

```json theme={null}
{
  "data": [
    {
      "id": "claude-sonnet-4-6",
      "display_name": "Claude Sonnet 4.6",
      "description": "Default model for everyday coding tasks"
    },
    { "id": "claude-opus-4-8" }
  ]
}
```

Claude Code keeps an entry when its `id` contains `claude` or `anthropic` anywhere in the string, matched case-insensitively, and ignores the rest. Provider-prefixed IDs such as `vertex_ai/claude-sonnet-4-6` or `bedrock/anthropic.claude-sonnet-4-5` pass the filter; an ID that contains neither substring doesn't. Before v2.1.223, Claude Code kept an entry only when its `id` began with `claude` or `anthropic`, which hid provider-prefixed IDs.

### Picker entries and caching

The picker is the interactive model list that opens when a developer runs `/model` in Claude Code. Each discovered entry uses `display_name` as its name when the gateway sends one that differs from the `id`. Otherwise the entry shows the model's name when Claude Code [recognizes the `id`](/docs/en/model-config#customize-pinned-model-display-and-capabilities), and the `id` when it doesn't. For example, an entry with the `id` `my-gateway-claude-sonnet-4-6` and no `display_name` appears as `Sonnet 4.6`.

Discovery adds only models that the [`availableModels` managed setting](/docs/en/settings-reference#availablemodels) allows.

Each entry also shows the model's `description`, collapsed to one line. An entry without a `description` reads "From gateway" instead. Before v2.1.257, every discovered entry read "From gateway".

A discovered ID doesn't get its own row when it matches a row already in the picker:

* Same ID: the discovered ID exactly matches an existing row's ID, or the two IDs are spellings of the same [Fable](/docs/en/model-config#work-with-fable) version.
* Same model as a built-in alias: when a discovered explicit ID names the model that a built-in alias currently resolves to, the picker shows only the alias row. For example, while `sonnet` resolves to `claude-sonnet-5-5`, a discovered `claude-sonnet-5-5` collapses into the `sonnet` row, and a discovered `claude-sonnet-5` still gets its own row.

Results are cached to `~/.claude/cache/gateway-models.json`, or `%USERPROFILE%\.claude\cache\gateway-models.json` on Windows, and refreshed on each startup. If you set [`CLAUDE_CONFIG_DIR`](/docs/en/env-vars), the cache lives under that directory instead. If the request fails or the gateway doesn't implement `/v1/models`, the picker falls back to the cached list from the previous startup or to the built-in model list. If your gateway serves Claude models under aliases that don't match the discovery filter, developers can add those aliases manually with the [model configuration](/docs/en/model-config) variables.

## Related resources

For the rest of the gateway documentation set and the underlying API references:

* [Gateway overview](/docs/en/gateways): what a gateway is and how to choose between Claude apps gateway and another product
* [Other LLM gateways](/docs/en/llm-gateway): how to roll out a gateway your organization runs and how it interacts with claude.ai subscriptions
* [Roll out an LLM gateway for your organization](/docs/en/llm-gateway-rollout): the admin checklist that uses this guide
* [Connect Claude Code to an LLM gateway](/docs/en/llm-gateway-connect): per-developer configuration and the troubleshooting table
* [Beta headers reference](https://platform.claude.com/docs/en/api/beta-headers): how to send the `anthropic-beta` header
* [Messages API](https://platform.claude.com/docs/en/api/messages): the API format an Anthropic-format gateway implements