# Roll out an LLM gateway for your organization
Source: https://code.claude.com/docs/en/llm-gateway-rollout

Deploy a gateway product for Claude Code: configure it to forward what Claude Code sends, issue developer credentials, distribute the configuration through managed settings, and verify the rollout.

This page walks an administrator through rolling out an LLM gateway for Claude Code. It assumes you have a gateway product deployed that meets the [gateway requirements](#gateway-requirements). Deploying or operating any specific product isn't covered here; deploy yours following its vendor's documentation.

> [!NOTE]
>
> * To connect Claude Code on your own machine to an existing gateway, see [Connect Claude Code to an LLM gateway](/docs/en/llm-gateway-connect)
> * For what Claude Code sends to a gateway and what to forward, see the [gateway compatibility guide](/docs/en/llm-gateway-protocol)

## Prerequisites

To complete the rollout, you'll need:

* A gateway deployed on your infrastructure, serving HTTPS at the exact address you'll distribute to developers, not an address that redirects to it, and configured to route Claude model names to your provider
* A provider credential for the gateway to forward with:
  * For the Anthropic API: an API key from the [Claude Console](https://platform.claude.com/settings/keys)
  * For a cloud provider: cloud credentials with model access. See the prerequisites on the [Amazon Bedrock](/docs/en/amazon-bedrock#prerequisites), [Google Cloud's Agent Platform](/docs/en/google-vertex-ai#prerequisites), or [Microsoft Foundry](/docs/en/microsoft-foundry#prerequisites) page
* A way to deliver settings files to developer machines, such as MDM or configuration management
  * If you don't have one yet, [how settings reach devices](/docs/en/admin-setup#decide-how-settings-reach-devices) compares the options

### Gateway requirements

Whichever product provides the gateway, it must:

* **Accept a supported API format**: one of the formats in the [API formats table](/docs/en/llm-gateway-protocol#api-formats). The rollout steps below assume the Anthropic Messages API at `POST /v1/messages`, which most gateways serve
* **Stream responses**: pass server-sent events through as they arrive, including keep-alive pings, instead of buffering the whole response; [streaming](/docs/en/llm-gateway-protocol#streaming) covers what buffering or stripped pings break
* **Route Claude model names**: map each name developers use to an upstream model. Claude Code sends a model name such as `claude-sonnet-4-6` in each request; in most gateway products the mapping is a model list or routing table in the gateway's own configuration
* **Forward headers and body unchanged**: pass `anthropic-beta`, `anthropic-version`, and the request body through in both directions; the [feature pass-through table](/docs/en/llm-gateway-protocol#feature-pass-through) maps each to the feature that breaks without it
* **Return upstream errors unmodified**: Claude Code's automatic recovery matches on error wording, so wrapping errors in the gateway's own envelope breaks it, unless the envelope's message carries one of the `capability_rejected:` tokens a [Claude apps gateway substitutes for cloud providers' error wording](/docs/en/claude-apps-gateway-config#upstream-error-messages)
* **Exempt the path from request-body WAF inspection**: Claude Code prompts carry source code and XML-style tags that match cross-site-scripting body rules; a WAF in front of the gateway returns `403` on real sessions while short test requests pass

Optionally, serve `GET /v1/models` so Claude Code can populate the model picker from your gateway with [model discovery](/docs/en/llm-gateway-protocol#model-discovery).

## Rollout steps

The rollout takes five steps, each with a checkpoint:

1. [Confirm the gateway routes your models](#confirm-the-gateway-routes-your-models)
2. [Issue each developer a credential](#issue-developer-credentials)
3. [Test Claude Code against the gateway](#test-claude-code-against-the-gateway)
4. [Distribute the base URL and credentials](#distribute-the-configuration)
5. [Verify from a developer machine](#verify-the-rollout)

The steps involve three different credentials, and the checkpoints name them by placeholder so you can tell which one is at fault when something fails:

| Credential | Who holds it | Placeholder in checkpoints |
| :- | :- | :- |
| Provider credential | The gateway, which forwards it to the upstream provider | Configured on the gateway; never appears in client commands |
| Gateway administrative credential | You, if your gateway product issues one for its admin or test interface | `<gateway-key>` |
| Developer key | Each developer, issued by the gateway in [Issue developer credentials](#issue-developer-credentials) | `<developer-key>` |

### Confirm the gateway routes your models

To confirm the gateway routes your models to your provider's API, send a minimal request. It needs two values from your deployment:

* `<gateway-key>` is an administrative, test, or developer key that the gateway accepts. If your gateway has no separate admin credential, [issue yourself a developer key](#issue-developer-credentials) first
* `model` is a Claude model name your gateway is configured to route

To send the request from your shell, replace the example URL with your gateway's and substitute both values:

> [tab] Bash or Zsh
>
> ```bash theme={null}
> curl -sS -w '\n%{http_code}\n' -X POST "https://llm-gateway.example.com/v1/messages" \
>   -H "Authorization: Bearer <gateway-key>" \
>   -H "anthropic-version: 2023-06-01" \
>   -H "content-type: application/json" \
>   -d '{"model": "claude-sonnet-4-6", "max_tokens": 1, "messages": [{"role": "user", "content": "."}]}'
> ```

> [tab] PowerShell
>
> ```powershell theme={null}
> Invoke-RestMethod -Method Post -Uri "https://llm-gateway.example.com/v1/messages" `
>   -Headers @{ "Authorization" = "Bearer <gateway-key>"; "anthropic-version" = "2023-06-01" } `
>   -ContentType "application/json" `
>   -Body '{"model": "claude-sonnet-4-6", "max_tokens": 1, "messages": [{"role": "user", "content": "."}]}'
> ```

**Checkpoint**: the response shows whether the gateway reached the provider:

* **`200` with a `content` field**: the gateway reached the provider. To confirm which model answered, check the gateway's logs, because a prefix or catch-all rule can route the name to a different model
* **An error that names the model**: check that the gateway routes that name and the provider serves it
* **Any other `404`**: check the URL path and that the gateway routes the name
* **`401` from the gateway**: check the key, and send it in the `x-api-key` header if your gateway reads that header
* **`401` from the provider**: the gateway's provider credential is wrong or expired

Repeat the request for each model name Claude Code will request, including its [background model](#what-to-distribute).

> [!NOTE]
>
> Avoid serving the gateway behind a redirect. A redirect can drop the request body or strip the credential header on inference requests, and [model discovery](/docs/en/llm-gateway-protocol#model-discovery) treats any redirect as a failure so the credential cannot leak to a redirect target.

### Issue developer credentials

If developers will [sign in with their company accounts](#set-up-sign-in-with-company-accounts), issue one key to test the gateway with.

Otherwise, create a key per developer at the gateway, so you can attribute usage and offboard developers individually.

Confirm a freshly issued key works against the gateway with the same request as [Confirm the gateway routes your models](#confirm-the-gateway-routes-your-models), replacing `<gateway-key>` with the new `<developer-key>`:

> [tab] Bash or Zsh
>
> ```bash theme={null}
> curl -sS -w '\n%{http_code}\n' -X POST "https://llm-gateway.example.com/v1/messages" \
>   -H "Authorization: Bearer <developer-key>" \
>   -H "anthropic-version: 2023-06-01" \
>   -H "content-type: application/json" \
>   -d '{"model": "claude-sonnet-4-6", "max_tokens": 1, "messages": [{"role": "user", "content": "."}]}'
> ```

> [tab] PowerShell
>
> ```powershell theme={null}
> Invoke-RestMethod -Method Post -Uri "https://llm-gateway.example.com/v1/messages" `
>   -Headers @{ "Authorization" = "Bearer <developer-key>"; "anthropic-version" = "2023-06-01" } `
>   -ContentType "application/json" `
>   -Body '{"model": "claude-sonnet-4-6", "max_tokens": 1, "messages": [{"role": "user", "content": "."}]}'
> ```

**Checkpoint**: a `200` with a `content` field means the developer key reaches the gateway and the gateway forwards it. A `401` here, when [the previous step](#confirm-the-gateway-routes-your-models) succeeded, means the developer key is wrong or hasn't taken effect at the gateway yet.

### Test Claude Code against the gateway

Run Claude Code through the gateway yourself before distributing anything, using the same configuration the rollout will deliver fleet-wide. Type these directly in a terminal, not in a `.env` or settings file; they last only for this terminal session, so closing it returns your machine to its normal configuration. Use `ANTHROPIC_API_KEY` instead of `ANTHROPIC_AUTH_TOKEN` if your gateway reads the `x-api-key` header:

> [tab] Bash or Zsh
>
> ```bash theme={null}
> export ANTHROPIC_BASE_URL=https://llm-gateway.example.com
> export ANTHROPIC_AUTH_TOKEN="<developer-key>"
> ```

> [tab] PowerShell
>
> ```powershell theme={null}
> $env:ANTHROPIC_BASE_URL = "https://llm-gateway.example.com"
> $env:ANTHROPIC_AUTH_TOKEN = "<developer-key>"
> ```

Then send a one-shot prompt through the gateway:

```bash theme={null}
claude -p "Reply with one word: connected"
```

**Checkpoint**: the prompt returns a response, and the request appears in the gateway's log as a `POST` to the `/v1/messages` path with status `200`. Claude Code appends a query string such as `?beta=true`, so match on the path, not the full URL. Check the failure message:

* `Not logged in`: check the gateway log. If it's empty, no credential reached the session and no request left the machine; re-run the exports in the shell you're testing from. If it shows a `401` from the gateway naming `x-api-key`, the gateway expects keys in that header instead; switch to `ANTHROPIC_API_KEY`. If it shows a `401` from `api.anthropic.com` or your provider's endpoint, fix the provider credential the gateway holds
* `Failed to authenticate. API Error: 401` means a credential was sent and rejected, and the gateway log says where: a `401` naming `api.anthropic.com` or your provider's endpoint means the gateway reached the upstream but its provider credential was rejected, so the developer key worked and the provider credential the gateway holds is wrong or a placeholder

A wrong or unreachable base URL produces a different symptom: Claude Code [retries the connection with backoff](/docs/en/errors#automatic-retries) and can sit with no output for several minutes before reporting an error. If the command appears to hang, check the gateway log instead of waiting; no arriving request means `ANTHROPIC_BASE_URL` doesn't point at the gateway.

### Distribute the configuration

Every developer machine needs the gateway address and a credential. You can distribute them centrally through [managed settings](/docs/en/managed-settings#delivery-mechanisms) or give developers the values to set themselves.

#### What to distribute

The same set of variables applies whichever path you choose. Most rollouts only need `ANTHROPIC_BASE_URL` and a credential; include the conditional rows when your gateway setup calls for them.

| Variable or setting | What it does | Include when |
| :- | :- | :- |
| `ANTHROPIC_BASE_URL` | Sends Claude Code's model requests to the gateway | Every rollout, unless you use a provider-specific base URL such as `ANTHROPIC_BEDROCK_BASE_URL` |
| `apiKeyHelper`, or a credential in `ANTHROPIC_AUTH_TOKEN` or `ANTHROPIC_API_KEY` | Authenticates each request to the gateway. The helper runs a command to fetch the key; the variables hold a static key, sent as `Authorization: Bearer` and `x-api-key` respectively | One of the three, unless developers sign in with their company accounts |
| [`inferenceIdpOidc`](/docs/en/settings-reference#inferenceidpoidc) | Lets developers [sign in with their company accounts](#set-up-sign-in-with-company-accounts). Requires Claude Code v2.1.347 or later | You distribute through managed settings, and your gateway accepts tokens from your identity provider |
| `ANTHROPIC_CUSTOM_HEADERS` | Adds extra HTTP headers to every API request | Your gateway requires a tenant or routing header on every request |
| `CLAUDE_CODE_GATEWAY_HINT_HEADERS` | Sends the [gateway hint headers](/docs/en/llm-gateway-protocol#gateway-hint-headers), which classify each request for routing and scheduling decisions at the gateway. Requires Claude Code v2.1.273 or later | Your gateway reads the hint headers |
| `CLAUDE_CODE_ENABLE_GATEWAY_MODEL_DISCOVERY` | Queries the gateway's `/v1/models` at startup and adds the returned IDs that contain `claude` or `anthropic` to the `/model` picker | Your gateway serves `/v1/models` and you want developers' pickers populated from it |
| `CLAUDE_CODE_DISABLE_EXPERIMENTAL_BETAS` | Stops Claude Code sending pre-release capability headers and body fields. [Disable pre-release capabilities](/docs/en/llm-gateway-protocol#disable-pre-release-capabilities) covers the exact scope | Your gateway forwards to an Amazon Bedrock or Google Cloud's Agent Platform upstream that rejects beta fields. See [Gateway requirements](#gateway-requirements) |
| `CLAUDE_CODE_SKIP_FAST_MODE_NETWORK_ERRORS` or `CLAUDE_CODE_SKIP_FAST_MODE_ORG_CHECK` | Restores [fast mode](/docs/en/fast-mode) when its availability check, which calls `api.anthropic.com` directly rather than following `ANTHROPIC_BASE_URL`, fails, is intercepted, or is skipped for lack of an Anthropic credential | Your organization uses fast mode, and developers authenticate with `ANTHROPIC_AUTH_TOKEN` alone, with a gateway-issued key in `ANTHROPIC_API_KEY` or from an `apiKeyHelper`, or your network blocks or intercepts direct requests to `api.anthropic.com`; [use fast mode behind proxies and LLM gateways](/docs/en/fast-mode#use-fast-mode-behind-proxies-and-llm-gateways) covers which of the two variables matches your configuration |
| `ANTHROPIC_MODEL` or [`ANTHROPIC_DEFAULT_HAIKU_MODEL`](/docs/en/model-config) | Set which model name Claude Code requests for the main session and for background traffic | Your gateway routes model names that don't match Claude Code's defaults, or you route [background functionality](/docs/en/model-config#environment-variables) to a different model. Route both the override names and the built-in model IDs Claude Code requests when no override is set, since some background sub-calls request a built-in ID regardless of the override |
| `ANTHROPIC_BEDROCK_BASE_URL`, `ANTHROPIC_VERTEX_BASE_URL`, `ANTHROPIC_FOUNDRY_BASE_URL`, or `ANTHROPIC_AWS_BASE_URL` with the [variables for that provider](/docs/en/llm-gateway-connect#route-to-a-cloud-provider-through-a-gateway) | Point Claude Code at the gateway through a provider-specific base URL. Amazon Bedrock and Google Cloud's Agent Platform also switch to those providers' native request format | Your gateway fronts Amazon Bedrock, Google Cloud's Agent Platform, Microsoft Foundry, or the Claude Platform on AWS; see [API formats](/docs/en/llm-gateway-protocol#api-formats) |

#### Distribute through managed settings

Deliver the variables through the `env` block of a [managed settings file](/docs/en/managed-settings#delivery-mechanisms), pushed by MDM, registry policy, or configuration management:

```json theme={null}
{
  "env": {
    "ANTHROPIC_BASE_URL": "https://llm-gateway.example.com"
  },
  "apiKeyHelper": "/usr/local/bin/get-gateway-key"
}
```

Add the conditional variables from the table to the same `env` block.

> [!NOTE]
>
> If your organization also uses server-managed settings, they can [take precedence over the managed settings file](/docs/en/server-managed-settings#settings-precedence). The file's `apiKeyHelper` and [`ANTHROPIC_BASE_URL`](/docs/en/server-managed-settings#per-key-exceptions-across-managed-sources) can then stop applying. If Claude Code refuses prompts from developers with a saved claude.ai login, see [When a machine's `apiKeyHelper` isn't in effect](/docs/en/server-managed-settings#machine-apikeyhelper-not-in-effect).

Don't include `forceLoginMethod`, `forceLoginOrgUUID`, or `forceLoginGatewayUrl` in managed settings alongside a gateway credential. `forceLoginMethod` or `forceLoginOrgUUID`, with any value, blocks `ANTHROPIC_API_KEY`, `ANTHROPIC_AUTH_TOKEN`, and `apiKeyHelper` at startup, and developers can't proceed. They see `This machine's managed settings require a first-party login`, or [`Administrator policy requires a Cloud gateway sign-in`](/docs/en/errors#administrator-policy-requires-a-cloud-gateway-sign-in) when the file sets `forceLoginMethod` to `"gateway"` or sets `forceLoginGatewayUrl`.

For the credential, distribute one [`apiKeyHelper`](/docs/en/llm-gateway-connect#rotate-credentials-with-apikeyhelper) command in the managed settings file as shown above; the command authenticates to your secrets store as the local developer, so each machine receives its own key. Alternatively, deliver each developer their key through your existing secrets process and have them set `ANTHROPIC_AUTH_TOKEN` themselves.

Some environments need separate delivery:

* The desktop app reads gateway routing from its third-party inference configuration; deploy that file through MDM alongside managed settings so desktop sessions route through the gateway too. See the [desktop third-party configuration docs](https://claude.com/docs/third-party/claude-desktop/configuration) and the [desktop gateway docs](https://claude.com/docs/third-party/claude-desktop/gateway)
* CI runners need `ANTHROPIC_BASE_URL` and the credential set in the [runner's environment](/docs/en/llm-gateway-connect#configure-each-surface)
* WSL on managed Windows machines reads the Windows managed settings only when [`wslInheritsWindowsSettings`](/docs/en/settings-reference#wslinheritswindowssettings) is `true`

#### Set up sign-in with company accounts

If developers reach your gateway through `ANTHROPIC_BASE_URL` and it accepts tokens from your identity provider, they can sign in to it with their company accounts instead of a gateway key. This works with Microsoft Entra ID, Okta, and other OpenID Connect providers that don't require a client secret. Requires Claude Code v2.1.347 or later.

To set up the sign-in, follow these steps:

**1. Register Claude Code with your identity provider**

Register Claude Code as a native or public client, and copy the client ID. If you already registered a client for Claude Desktop, register another one for Claude Code so that you can turn off each app's sign-in separately.

**2. Choose who can sign in**

Assign the application to the users or groups who can use your gateway. Microsoft Entra ID lets everyone in your tenant sign in until you [restrict the application](https://learn.microsoft.com/entra/identity-platform/howto-restrict-your-app-to-a-set-of-users).

**3. Add the redirect address**

Add the address that your identity provider sends developers back to after they sign in:

* **Microsoft Entra ID**: under **Mobile and desktop applications**, add `http://127.0.0.1/gateway-sign-in/callback`. If the portal refuses the address, add it in the app manifest as a redirect URI for a public client
* **Okta, or another provider that requires an exact port**: choose a port, such as `53180`, and add `http://127.0.0.1:53180/gateway-sign-in/callback`

**4. Have your gateway check each token**

Have your gateway check the signature, issuer, expiry, and audience, the `aud` claim, of every token from your identity provider. To keep out tokens issued for other applications, accept only these audiences:

* **ID token**: Claude Code's client ID, or Claude Desktop's if the gateway serves both
* **Access token**, if you switch to one under **Choose which token to send**: the audience assigned to your gateway

**5. Write the sign-in settings**

To point Claude Code at your gateway and identity provider, set the gateway's address and [`inferenceIdpOidc`](/docs/en/settings-reference#inferenceidpoidc), as in this example:

```json managed-settings.json theme={null}
{
  "env": {
    "ANTHROPIC_BASE_URL": "https://llm-gateway.example.com"
  },
  "inferenceIdpOidc": {
    "clientId": "YOUR_CLIENT_ID",
    "issuer": "https://YOUR_ORG.okta.com",
    "redirectPort": 53180
  }
}
```

For Microsoft Entra ID, omit `redirectPort` and set `issuer` to `https://login.microsoftonline.com/YOUR_TENANT_ID/v2.0`.

**6. Choose which token to send**

Claude Code sends the gateway an ID token in the `Authorization: Bearer` header. If your gateway needs an access token, add [`bearerTokenType` and `scopes`](/docs/en/settings-reference#inferenceidpoidc) to `inferenceIdpOidc`, and have the gateway check for its own audience.

**7. Deploy the sign-in settings**

To turn on the sign-in, deploy the settings in one [managed settings file or device-wide MDM policy](/docs/en/managed-settings#delivery-mechanisms). These cases decide which:

* **If you already have a device-wide MDM policy for Claude Code**: add them to it, because Claude Code then reads `inferenceIdpOidc` only from there
* **If you use a [policy helper](/docs/en/settings-reference#policyhelper)**: add them to the MDM policy or managed settings file that names it

**8. Tell developers how to sign in**

On each computer, developers sign in as follows:

* **Terminal**: run `claude`, then run `/login` if the sign-in screen doesn't open by itself. Press Enter, and sign in on the page that opens in the browser
* **VS Code**: send a message. On the sign-in screen that opens, click **Cloud gateway**, then **Sign in**

Use different settings on the following machines:

* **CI runners, [self-hosted runners](/docs/en/self-hosted-environments), and other machines where nobody can sign in**: omit `inferenceIdpOidc`. For CI runners, set a [credential](/docs/en/llm-gateway-connect#configure-each-surface) in its place.
* **Machines with a Claude Code version before v2.1.347**: keep the credential they use now, such as an [`apiKeyHelper`](/docs/en/settings-reference#apikeyhelper), until they update. Earlier versions ignore `inferenceIdpOidc`.

**Checkpoint**: have a developer sign in and run `/status`. The `Gateway sign-in` line names their account.

#### The HIPAA configuration behind a gateway

Sessions that go through a gateway aren't eligible for the HIPAA configuration. [Check how developers sign in and connect](/docs/en/hipaa-setup#check-how-developers-sign-in-and-connect) lists which sign-in and connection methods are.

To restrict features for those sessions in the managed settings file, use the keys in [Map egress paths to managed controls and events](/docs/en/monitoring-usage#map-egress-paths-to-managed-controls-and-events). These keys don't make a session eligible for the HIPAA configuration, and they don't cover everything the configuration changes. For example:

* **Cloud sessions**: no managed key turns them off. See [Admin console controls](/docs/en/desktop#admin-console-controls)
* **Anthropic credentials in child processes**: the configuration [removes them](/docs/en/hipaa-setup#anthropic-credentials-in-commands-hooks-and-mcp-servers) from the processes Claude Code starts, and no settings key does only that

Don't use `CLAUDE_CODE_DISABLE_NONESSENTIAL_TRAFFIC` in place of these keys. It turns off some of these features, but it also turns off the auto-updater, and it leaves WebFetch on.

#### Hand developers the values to set themselves

If you don't have managed-settings distribution in place, send each developer what they need to follow the [connect page](/docs/en/llm-gateway-connect#configure-claude-code-yourself):

* The gateway URL
* Their personal credential
* The variable to put the credential in:
  * `ANTHROPIC_AUTH_TOKEN` for a bearer-token gateway
  * `ANTHROPIC_API_KEY` for an `x-api-key` gateway
* Any conditional variables from the [What to distribute table](#what-to-distribute), with their values

**Checkpoint**: on a developer machine, check that the configuration arrived:

* `claude` starts a session without showing the login screen. With [company sign-in](#set-up-sign-in-with-company-accounts), developers see the **Sign in to your organization's gateway** screen during first-run setup, or when they run `/login`
* On the **Status** tab of `/status`, a base URL line, such as `Anthropic base URL`, shows the gateway address. For managed distribution, the `Setting sources` line includes managed settings

If there's no base URL line, the configuration didn't reach the machine. For a login screen other than the company sign-in screen, check that the settings file or variables arrived, then see [Troubleshoot gateway errors](/docs/en/llm-gateway-connect#troubleshoot-gateway-errors).

### Verify the rollout

Confirm everything works from a developer machine, not the gateway host, so the test covers the network path developers use. Send a streaming request, which checks the endpoint, streaming pass-through, and model routing at once:

> [tab] Bash or Zsh
>
> ```bash theme={null}
> curl -N -X POST "https://llm-gateway.example.com/v1/messages" \
>   -H "Authorization: Bearer <developer-key>" \
>   -H "anthropic-version: 2023-06-01" \
>   -H "content-type: application/json" \
>   -d '{"model": "claude-sonnet-4-6", "max_tokens": 16, "stream": true, "messages": [{"role": "user", "content": "count to 3"}]}'
> ```

> [tab] PowerShell
>
> ```powershell theme={null}
> $body = '{"model": "claude-sonnet-4-6", "max_tokens": 16, "stream": true, "messages": [{"role": "user", "content": "count to 3"}]}'
> $body | curl.exe -N -X POST "https://llm-gateway.example.com/v1/messages" `
>   -H "Authorization: Bearer <developer-key>" `
>   -H "anthropic-version: 2023-06-01" `
>   -H "content-type: application/json" `
>   --data-binary '@-'
> ```

You should see `data:` lines arrive incrementally. The whole response arriving at once after a pause means the gateway is buffering, which stalls Claude Code. For an error, see the [routing checkpoint](#confirm-the-gateway-routes-your-models). Repeat per model name.

Then start `claude`, send a message, and match what you see:

* The **Sign in to your organization's gateway** screen, or `You are not signed in to your organization's gateway`: sign in with your [company account](#set-up-sign-in-with-company-accounts). Press Enter on the screen, or run `/login` if you're in a session
* Another login screen, or `Not logged in` with nothing new in the gateway log: no gateway credential is in use. Check that the [configuration](#distribute-the-configuration) arrived, then see [Troubleshoot gateway errors](/docs/en/llm-gateway-connect#troubleshoot-gateway-errors)
* `Please run /login · API Error: 401`, `Not logged in`, or `Invalid API key` with a `401` in the gateway log: check who wrote the `401`. Fix the developer key or its header if the gateway wrote it, or the provider credential it holds if it came from `api.anthropic.com` or your provider's endpoint
* A one-time prompt to approve the key in `ANTHROPIC_API_KEY`: approve it if it's the developer key for a gateway that reads the `x-api-key` header

If your organization uses [fast mode](/docs/en/fast-mode), run `/fast`. If it reports fast mode as unavailable or disabled, find the message and its fix in [Use fast mode behind proxies and LLM gateways](/docs/en/fast-mode#use-fast-mode-behind-proxies-and-llm-gateways).

Finally, check the gateway's logs for the message you sent. The credential identifies the developer, and the [`x-claude-code-session-id` header](/docs/en/llm-gateway-protocol#request-headers) groups requests by session. If a feature fails, check the [gateway requirements](#gateway-requirements).

## Maintain the gateway

To keep the gateway working after rollout, watch for these changes:

| Change | Symptom when the gateway hasn't kept up | Action |
| :- | :- | :- |
| New Claude Code releases add `anthropic-beta` values and request body fields | The gateway log shows `400` responses after developers update Claude Code; see [feature pass-through](/docs/en/llm-gateway-protocol#feature-pass-through) | Forward `anthropic-*` headers and request bodies verbatim; test new Claude Code releases against the gateway before they reach developers, checking the areas in [Plan Claude Code version upgrades](#plan-claude-code-version-upgrades) |
| New Claude models become available | Developers who select the new model see a [`Switched to`](/docs/en/model-config#when-a-model-is-not-available-to-your-account) notice or an error such as [`There's an issue with the selected model`](/docs/en/errors#theres-an-issue-with-the-selected-model) | Add the model name to the gateway's routing configuration, then re-run the [routing check](#confirm-the-gateway-routes-your-models). If you distribute `ANTHROPIC_MODEL` or the default-model variables, update the managed settings |
| Credentials expire or need rotation | All developer requests start failing with `401` from the upstream | Rotate the gateway's provider credential on its own schedule; developer keys rotate at the gateway, and an [`apiKeyHelper`](/docs/en/llm-gateway-connect#rotate-credentials-with-apikeyhelper) handles per-developer rotation without redistributing settings |

When sizing per-key rate limits, account for Claude Code's [automatic retries](/docs/en/errors#automatic-retries) of temporary `429` responses and other transient failures.

### Plan Claude Code version upgrades

Some Claude Code behavior is built into the installed version rather than set at your gateway, so moving developers to a new release can change behavior across your deployment even when the gateway configuration hasn't changed. To control when that happens, pin developers to a tested version with [`requiredMaximumVersion`](/docs/en/settings-reference#requiredmaximumversion), or with [`DISABLE_UPDATES`](/docs/en/setup#disable-auto-updates) if you distribute Claude Code through your own channel. Before you raise the pin, read the new release's [changelog](/docs/en/changelog) entry and [test it against the gateway](#test-claude-code-against-the-gateway).

When you test a release, check for [`400` errors that name a new field](#maintain-the-gateway). The table below covers version-dependent changes that don't produce an error, with the setting that keeps each one constant across upgrades.

| Area | What can change when developers upgrade | Setting that keeps it constant |
| :- | :- | :- |
| Feature-flag defaults | Sessions that [don't fetch feature flags from Anthropic](/docs/en/env-vars#features-that-need-feature-flag-fetching), such as sessions on a cloud provider or with telemetry turned off, use the flag defaults built into the installed version. When a release changes one of those defaults, the behavior changes for those developers as soon as they upgrade | The version pin itself, `requiredMaximumVersion` or `DISABLE_UPDATES` |
| Model capability assumptions | A model ID that the installed version doesn't recognize, such as the gateway alias `prod-opus`, runs on default assumptions for [adaptive reasoning](/docs/en/model-config#adaptive-reasoning-and-fixed-thinking-budgets), the effort parameter, and the [context window](/docs/en/model-config#correct-the-window-for-a-gateway-or-custom-model-id) until a later version recognizes the ID or you map it | Route Anthropic model IDs at the gateway, or add a [`modelOverrides`](/docs/en/model-config#override-model-ids-per-version) entry that maps the Anthropic model ID to your alias. On a cloud provider connection, you can instead [declare a pinned model's capabilities](/docs/en/model-config#customize-pinned-model-display-and-capabilities) |
| Default model and aliases | The model that new sessions start on by default, and the models that aliases such as `opus` and `sonnet` resolve to, are [built into each version](/docs/en/model-config#pin-models-for-third-party-deployments) and can change when developers upgrade | [`ANTHROPIC_DEFAULT_MODEL`](/docs/en/model-config#set-a-default-model-for-new-sessions) for the model new sessions start on, and the [`ANTHROPIC_DEFAULT_*_MODEL` variables](/docs/en/model-config#environment-variables), such as `ANTHROPIC_DEFAULT_OPUS_MODEL`, for what each alias resolves to. `ANTHROPIC_DEFAULT_MODEL` requires Claude Code v2.1.236 or later |

## Related resources

* [Connect Claude Code to an LLM gateway](/docs/en/llm-gateway-connect): the developer-facing setup steps, with per-surface configuration and a troubleshooting table you can hand to developers
* [Gateway compatibility guide](/docs/en/llm-gateway-protocol): the reference for gateway operators, covering endpoints, headers to forward, and the feature pass-through table
* [Which value Claude Code uses](/docs/en/settings#which-value-claude-code-uses): how managed, project, and user settings combine
* [Delivery mechanisms](/docs/en/managed-settings#delivery-mechanisms): where the managed file goes on each platform
* [Set up Claude Code for your organization](/docs/en/admin-setup): the wider rollout this gateway is one part of, including policy enforcement, usage visibility, and data handling