# Control MCP server access for your organization
Source: https://code.claude.com/docs/en/managed-mcp

Restrict which MCP servers users can add or connect to, or provide servers to every user, with managed configuration files, managed settings, allowlists, and denylists.

By default, anyone running Claude Code can connect any [MCP server](/docs/en/mcp) they choose. Anthropic reviews connectors against its [listing criteria](https://claude.com/docs/connectors/building/review-criteria) before adding them to the [Anthropic Directory](https://claude.ai/directory), but doesn't security-audit or manage any MCP server. As an administrator, you can restrict which servers run in your organization, from deploying a fixed approved set to disabling MCP entirely, and you can provide servers to every user.

These restrictions cover the servers Claude Code loads itself, including the claude.ai connectors it fetches. For the controls on connectors in cloud and desktop app sessions, see [How connectors reach Claude Code](/docs/en/mcp#how-connectors-reach-claude-code).

This page covers how to:

* [Choose a pattern](#choose-a-pattern) that matches how much control you need
* [Deploy a fixed server set with `managed-mcp.json`](#exclusive-control-with-managed-mcp-json), including how to [disable MCP entirely](#disable-mcp-entirely)
* [Provide servers through managed settings](#provide-servers-through-managed-settings) while users keep their own
* [Control servers with allowlists and denylists](#policy-based-control-with-allowlists-and-denylists)
* [Tell users what to expect](#how-restrictions-appear-to-users) when a restriction blocks a server
* [Monitor which servers your organization actually uses](#monitor-mcp-usage)

> [!NOTE]
>
> The [Security](/docs/en/security) page covers the MCP threat model and how to evaluate a server before approving it. [Decide what to enforce](/docs/en/admin-setup#decide-what-to-enforce) covers MCP restrictions alongside the other administrative controls.

## Choose a pattern

Claude Code supports a range of restriction levels. Each pattern uses one or more of the mechanisms covered below: `managed-mcp.json` for deploying a fixed set, the `managedMcpServers` managed setting for providing servers alongside the ones users add, and `allowedMcpServers`/`deniedMcpServers` for filtering what users configure.

| Pattern | What it does | Configure |
| :- | :- | :- |
| **Disable MCP** | No servers load except those that [load under exclusive control](#exclusive-control-with-managed-mcp-json) | `managed-mcp.json` with an empty server map |
| **Fixed deployment** | Every user gets the servers you list, and servers they configure in Claude Code don't load | `managed-mcp.json` with the servers you want |
| **Provided servers** | Every user gets the remote servers you list and keeps their own | `managedMcpServers` in managed settings |
| **Approved catalog** | Publish a list of approved servers; users add the ones they want, anything else is blocked | `allowedMcpServers` + `allowManagedMcpServersOnly: true` |
| **Plugin servers only** | Users can't add servers through `~/.claude.json` or `.mcp.json`; [skills-directory plugins](/docs/en/plugins/loading#skills-directory-plugins-blocked-by-managed-settings) stop loading as plugins, and servers from other plugins still load | [`strictPluginOnlyCustomization`](/docs/en/settings-reference#strictpluginonlycustomization) with `mcp` in the list |
| **Soft allowlist** | Enforce an allowlist that users can broaden in their own settings | `allowedMcpServers` without `allowManagedMcpServersOnly` |
| **Denylist only** | Block known-bad servers | `deniedMcpServers` |
| **No restrictions** | Users add anything | Don't deploy any managed MCP configuration. If you use the [Enterprise Admin Console](https://claude.com/docs/third-party/claude-desktop/admin-console-claude-code), keep the **Allow local MCP servers** switch on |

> [!NOTE]
>
> Claude Code doesn't have a built-in MCP server registry that users can browse and install from. For the approved-catalog pattern, share the approved list and its `claude mcp add` commands somewhere your users will find them, such as an internal wiki, or distribute the servers as plugins through a [managed plugin marketplace](/docs/en/plugins/org#restrict-what-users-can-install) so users can browse and install them from `/plugin`.

## Exclusive control with managed-mcp.json

When you deploy a `managed-mcp.json` file, the MCP servers that can still load include:

* The servers the file defines
* Servers you [provide through `managedMcpServers`](#provide-servers-through-managed-settings)
* In-process servers that the app that started the session registers, such as the VS Code extension's own server, or the desktop app's [connectors](/docs/en/mcp#how-connectors-reach-claude-code) and the [servers users add to it](#local-servers-in-claude-desktop)
* The server that Claude Code creates when a [mod](/docs/en/plugins/mods/overview) [adds tools](/docs/en/plugins/mods/api#add-a-tool). To block the tools that your users' mods add, [stop user-installed mods from loading](/docs/en/plugins/mods/admin#stop-user-installed-mods-from-loading).
* The built-in [Claude in Chrome](/docs/en/chrome) server, if you [allow it alongside the managed set](#allow-claude-in-chrome-alongside-the-managed-set)
* On a self-hosted runner with Claude Code v2.1.301 or later, the `claude-code-remote` server, with [only its repository tools](/docs/en/self-hosted-environments-configuration#turn-off-built-in-session-tools)

From their next launch, users can't use the servers in `.mcp.json` and `~/.claude.json` files or in [plugins](/docs/en/mcp#plugin-provided-mcp-servers). They also can't add servers with the [`--mcp-config` CLI flag](/docs/en/cli-reference#cli-flags). The file also suppresses the claude.ai connectors Claude Code fetches itself unless you [allow them alongside the managed set](#allow-claude-ai-connectors-alongside-the-managed-set).

### Deploy managed-mcp.json

`managed-mcp.json` is a standalone file, so it cannot be delivered through [server-managed settings](/docs/en/server-managed-settings). To deliver servers through managed settings instead, without exclusive control, use [`managedMcpServers`](#provide-servers-through-managed-settings).

Any process that can write to a system path with administrator privileges can deploy the file. Across a fleet, that's usually through device management tooling, such as Jamf or a configuration profile on macOS, Group Policy or Intune on Windows, or your fleet management of choice on Linux. Claude Code looks for the file at one of these paths:

| Platform | Path |
| :- | :- |
| macOS | `/Library/Application Support/ClaudeCode/managed-mcp.json` |
| Linux and WSL | `/etc/claude-code/managed-mcp.json` |
| Windows | `C:\Program Files\ClaudeCode\managed-mcp.json` |

The file uses the same format as a project [`.mcp.json`](/docs/en/mcp#project-scope) file:

```json theme={null}
{
  "mcpServers": {
    "github": {
      "type": "http",
      "url": "https://api.githubcopilot.com/mcp/"
    },
    "sentry": {
      "type": "http",
      "url": "https://mcp.sentry.dev/mcp"
    },
    "company-internal": {
      "type": "stdio",
      "command": "/usr/local/bin/company-mcp-server",
      "args": ["--config", "/etc/company/mcp-config.json"],
      "env": {
        "COMPANY_API_URL": "https://internal.example.com"
      }
    }
  }
}
```

### Authenticate with per-user credentials

Any user on the machine can read this file, so don't store API keys or other credentials in `env` blocks. Pass per-user credentials with one of these instead:

* [`${VAR}` expansion](/docs/en/mcp#environment-variable-expansion-in-mcp-json) to read secrets from each user's environment.
* [OAuth or per-user headers](/docs/en/mcp#authenticate-with-remote-mcp-servers) so each user authenticates as themselves.
* [`headersHelper`](/docs/en/mcp#use-dynamic-headers-for-custom-authentication) to generate credentials at connection time.

### Servers passed with `--mcp-config` or `--strict-mcp-config`

When a session receives servers through `--mcp-config` while a `managed-mcp.json` that Claude Code can read and parse is deployed, what the user sees differs between a workstation and a cloud session:

* On a workstation, Claude Code exits at startup with `You cannot dynamically configure MCP servers when an enterprise MCP config is present`.
* In [cloud sessions](/docs/en/claude-code-on-the-web) on a host with the file deployed, Claude Code skips the claude.ai connectors and other servers the cloud host delivers through `--mcp-config`, apart from [a few exceptions](#exclusive-control-with-managed-mcp-json). A [self-hosted runner](/docs/en/self-hosted-environments-configuration#mcp-servers) is one such host. Nothing in the session tells the user which servers Claude Code skipped. Claude Code names them in a warning on its stderr, which a self-hosted runner records at the `debug` log level.

The `--strict-mcp-config` flag asks to replace the managed set. If a user passes it while such a file is deployed, Claude Code exits at startup on a workstation and in a cloud session alike.

### How allowlists and denylists apply to the managed set

To keep a `managed-mcp.json` server from loading, add a matching `deniedMcpServers` entry in managed or user settings. Servers in the file need an `allowedMcpServers` entry only if they use [`${VAR}` expansion](/docs/en/mcp#environment-variable-expansion-in-mcp-json) outside `env`.

Before users upgrade from v2.1.304 or earlier, find the `managed-mcp.json` servers that your `allowedMcpServers` list blocks. Add those servers to the `deniedMcpServers` list in managed settings, or deploy a separate `managed-mcp.json` file per user group. Otherwise these servers load without notice:

* **From v2.1.259**: servers with no `${VAR}` expansion
* **From v2.1.305**: servers with expansion only in `env`

### Validate the configuration

To confirm the file is in effect, run two checks on a managed machine:

1. `claude mcp list` shows only the servers in `managed-mcp.json`, plus any you provide through `managedMcpServers`. Two other results mean something is wrong:
   * If a user's own servers still appear, Claude Code isn't reading the file, so check its path and the permissions on its parent directories.
   * If the file's servers don't appear and the `MCP config diagnostics` section lists errors for the enterprise config, fix those errors, then have the user restart Claude Code.
2. `claude mcp add --transport http test https://example.com/mcp` fails with `Cannot add MCP server: enterprise MCP configuration is active and has exclusive control over MCP servers`. The URL doesn't need to be a real server, since the policy check rejects the command before anything is contacted.

### Disable MCP entirely

Deploy a `managed-mcp.json` containing an empty server map to block every MCP server except the ones that [load under exclusive control](#exclusive-control-with-managed-mcp-json):

```json theme={null}
{
  "mcpServers": {}
}
```

`claude mcp add` fails with the enterprise-policy error above. Servers users had previously configured in Claude Code stop loading by each user's next session. Servers you provide through `managedMcpServers`, and anything else you allow alongside the managed set, [still load](#exclusive-control-with-managed-mcp-json) under an empty map, so leave those keys unset.

In local Code tab sessions, the servers that users add to Claude Desktop also still load. To block them there, set `allowedMcpServers` to `[]` and `allowManagedMcpServersOnly` to `true` [where Claude Desktop reads your lists](#local-servers-in-claude-desktop), and don't set `desktopMcpServersListScope` to `"off"`.

### Allow claude.ai connectors alongside the managed set

By default, deploying `managed-mcp.json` suppresses the [claude.ai connectors](/docs/en/mcp#use-mcp-servers-from-claude-ai) Claude Code fetches itself, including connectors an administrator configured for the organization in the claude.ai admin console. To load those connectors alongside the servers in `managed-mcp.json`, set `"allowAllClaudeAiMcps": true` in a [managed settings source](/docs/en/admin-setup#decide-how-settings-reach-devices).

With the setting enabled, Claude Code loads the same claude.ai connectors it would load if `managed-mcp.json` weren't deployed. [Allowlists and denylists](#policy-based-control-with-allowlists-and-denylists) still apply to those connectors, so you can block specific ones with `deniedMcpServers`. The setting affects only the claude.ai connectors Claude Code fetches itself; plugin-provided servers stay suppressed.

Cloud sessions and the desktop app's local and SSH sessions receive connectors another way, described in [How connectors reach Claude Code](/docs/en/mcp#how-connectors-reach-claude-code). A `managed-mcp.json` on the host that runs a cloud session, such as a [self-hosted runner host](/docs/en/self-hosted-environments-configuration#mcp-servers), suppresses that session's connectors whether or not you set `allowAllClaudeAiMcps`. No `managed-mcp.json` reaches the connectors the desktop app delivers to its local and SSH sessions.

Claude Code reads `allowAllClaudeAiMcps` only from admin-controlled policy tiers: server-managed settings, an MDM-deployed plist or HKLM registry key, or a system `managed-settings.json` file. Placing it in user or project settings has no effect, so users cannot re-enable connectors that exclusive control suppressed.

### Allow Claude in Chrome alongside the managed set

By default, when you deploy `managed-mcp.json`, Claude Code blocks the built-in [Claude in Chrome](/docs/en/chrome) server in terminal sessions. Users don't get the [extension install prompt](/docs/en/chrome#install-the-extension-when-claude-asks), and a session where the user [turned on Chrome by default](/docs/en/chrome#enable-chrome-by-default) starts without it and prints no warning. If a user who could otherwise run Claude in Chrome starts `claude --chrome`, Claude Code exits at startup with an error that names the `allowClaudeInChromeWithManagedMcp` setting.

To let users run Claude in Chrome alongside the managed set, set `"allowClaudeInChromeWithManagedMcp": true` in the device's own managed settings. Put it in an MDM-deployed plist, an HKLM registry key, or a system `managed-settings.json` file, whichever of those Claude Code [selects](/docs/en/managed-settings#precedence-within-the-managed-tier) on that device. Requires Claude Code v2.1.282 or later. Claude Code reads the setting only from those device sources, even when [server-managed settings](/docs/en/server-managed-settings) deliver the rest of your policy. A [`deniedMcpServers`](#policy-based-control-with-allowlists-and-denylists) entry for `claude-in-chrome` still blocks the server with the setting on.

## Provide servers through managed settings

To give every user a set of remote MCP servers without taking exclusive control of MCP, list them under `managedMcpServers` in a [managed settings source](/docs/en/admin-setup#decide-how-settings-reach-devices): server-managed settings, a [Claude apps gateway](/docs/en/claude-apps-gateway-config#what-goes-in-cli) policy, an MDM profile or registry policy, or `managed-settings.json`. Users keep the servers they add themselves and receive yours in addition. Requires Claude Code v2.1.259 or later. Earlier clients ignore the key.

The value is an object keyed by server name. Each entry has the same shape as an HTTP or SSE server in a project [`.mcp.json`](/docs/en/mcp#project-scope) file, including the optional `headers` and `oauth` members described in [Authenticate with remote MCP servers](/docs/en/mcp#authenticate-with-remote-mcp-servers). This example provides a search server that each user signs in to with OAuth, and a records server that sends a header your organization issues:

```json theme={null}
{
  "managedMcpServers": {
    "search": {
      "type": "http",
      "url": "https://search.example.com/mcp"
    },
    "records": {
      "type": "http",
      "url": "https://records.example.com/mcp",
      "headers": {
        "X-Records-Key": "key-issued-for-all-claude-code-users"
      }
    }
  }
}
```

Anyone who can read the managed settings on a machine, including the user, can read a header value you set here. Use a credential issued for that whole audience, or leave `headers` out and let each user sign in with OAuth.

### What an entry can contain

Claude Code loads an entry only when it passes every check below. It drops an entry that fails one, records a notice you can read with `/status`, and still loads the other entries:

* `type` is `http` or `sse`. As in `.mcp.json`, `streamable-http` is accepted as an alias for `http`.
* `url` is an `https://` URL. Claude Code refuses a plain `http://` URL, including one that points at `localhost`.
* The entry has no `command`, `args`, `env`, or `headersHelper` member.
* No value contains a `${VAR}` reference. Claude Code doesn't expand environment variables in these entries, so write literal values.
* The server name contains only letters, numbers, hyphens, and underscores, and no key or value contains control or invisible formatting characters.

Claude Desktop has a managed setting with the same name whose value is an array of a different entry shape, so don't copy one into the other. Claude Code doesn't accept the array form and records a notice instead of loading it.

A Claude apps gateway runs the same checks when it boots; see [MCP servers in a policy](/docs/en/claude-apps-gateway-config#mcp-servers-in-a-policy).

### How provided servers load

These rules decide what loads when a provided server overlaps with another server definition or with another setting on this page:

* A provided server takes precedence over a server with the same name in local, project, or user scope, and over a plugin server or claude.ai connector that points at the same URL.
* If you also deploy `managed-mcp.json`, Claude Code loads its servers and the provided servers together, and the file's entry takes precedence when both define a name.
* Provided servers keep loading when [`strictPluginOnlyCustomization`](/docs/en/settings-reference#strictpluginonlycustomization) locks the `mcp` surface.
* To block a provided server, add a matching `deniedMcpServers` entry in managed or user settings. Provided servers skip the `allowedMcpServers` check.

When you haven't also deployed `managed-mcp.json`, the per-run flags keep their meaning:

* A server a user passes with `--mcp-config` under the same name replaces the provided one for that run and is checked against `allowedMcpServers`.
* `--strict-mcp-config` leaves provided servers out along with every other configured server.

With `managed-mcp.json` deployed, both flags behave as [Exclusive control with managed-mcp.json](#exclusive-control-with-managed-mcp-json) describes.

### What users can see and change

Users can't edit or remove a provided server:

* `claude mcp remove` reports that the server is provided by the organization.
* When you haven't also deployed `managed-mcp.json`, an entry a user adds under the same name is saved but not used while yours is present.
* Users can still turn a provided server off for themselves in [`/mcp`](/docs/en/mcp#disable-a-server-without-removing-it), which lists provided servers under **Managed MCPs**.

`claude mcp get` and `/mcp` show a provided server's URL as its host only, for example `https://mcp.example.com/…`, and `claude mcp get` shows its header names without their values.

### Where `managedMcpServers` applies

To provide servers to your users, you must put the `managedMcpServers` setting in an [admin source](/docs/en/managed-settings#how-claude-code-combines-managed-sources), such as server-managed settings or a managed settings file. If users don't get the servers you provide, start by checking these causes:

* **You set `managedMcpServers` somewhere users can edit**: Claude Code ignores it in user, project, and local settings files and in the per-user Windows registry (HKCU).
* **You use more than one admin source**: by default, Claude Code takes servers from one of them, [chosen by rank](/docs/en/managed-settings#how-claude-code-combines-managed-sources). To provide the servers from every admin source, [merge the sources](/docs/en/managed-settings#compose-every-managed-source).
* **Users work in the Claude Desktop app**: Claude Code doesn't read `managedMcpServers` in Cowork sessions, or in the Code tab on a [third-party deployment](https://claude.com/docs/third-party/claude-desktop/overview).

### When provided servers connect

When `managedMcpServers` arrives through server-managed settings, its timing follows [Fetch and caching behavior](/docs/en/server-managed-settings#fetch-and-caching-behavior):

* On a machine with cached settings, Claude Code withholds the cached copy of this key until the server confirms the settings for the session, and waits for that confirmation before it loads MCP servers. If the confirmation fails, the session continues without the provided servers and `/status` says they are withheld.
* On a machine's first launch, with nothing cached yet, an interactive session that starts before the settings arrive connects the provided servers as soon as they do, and a `claude -p` run that has already started can finish without them.

With [gateway sign-in](/docs/en/claude-apps-gateway-config#precedence-with-other-managed-sources), Claude Code loads the policy before the session starts, so neither case delays or skips the provided servers.

Interactive sessions that are already running apply your edits to the key:

* **Add a server**: Claude Code connects it when the updated settings arrive, without a restart.
* **Change a server's entry**: those sessions reconnect to it with the new definition.
* **Remove a server**: a running interactive session disconnects it once it reads the changed settings. A non-interactive (`-p`) run keeps it until it ends.

## Policy-based control with allowlists and denylists

The `allowedMcpServers` and `deniedMcpServers` lists filter which configured servers can load. [Some servers skip the allowlist](#servers-that-skip-the-allowlist-check). Both lists also filter servers a user passes with the [`--mcp-config`](/docs/en/cli-reference#cli-flags) flag, other than in-process `type: "sdk"` entries. The `--strict-mcp-config` flag doesn't bypass either list.

To make the allowlist authoritative, set `allowedMcpServers` and `allowManagedMcpServersOnly: true` together in a [managed settings source](/docs/en/admin-setup#decide-how-settings-reach-devices). If you leave the `allowManagedMcpServersOnly` setting off, users can broaden your allowlist from any settings file, including `~/.claude/settings.json`. See [Restrict the allowlist to managed settings only](#restrict-the-allowlist-to-managed-settings-only).

> [!NOTE]
>
> Setting the `allowManagedPermissionRulesOnly` key, which governs [permission rules](/docs/en/permissions#managed-settings), doesn't enforce the MCP allowlist.

### Match servers by URL, command, or name

`allowedMcpServers` and `deniedMcpServers` are lists of entries. Each entry is an object with a single key that identifies servers by their URL, their command, or their name:

| Key | Matches | Use for |
| :- | :- | :- |
| `serverUrl` | A remote server URL, exact or with `*` wildcards | HTTP and SSE servers |
| `serverCommand` | The exact command and arguments that start a stdio server | Stdio servers |
| `serverName` | The user-assigned label. Exact match only; wildcards are not expanded | Either type, but see [How `serverName` entries match](#how-servername-entries-match) |

Leaving `allowedMcpServers` unset is different from setting it to an empty array:

| Setting | Unset (default) | Empty array `[]` | Populated |
| :- | :- | :- | :- |
| `allowedMcpServers` | No servers blocked | No servers allowed, apart from [those that skip the allowlist check](#servers-that-skip-the-allowlist-check) | Only matching servers allowed, apart from [those that skip the allowlist check](#servers-that-skip-the-allowlist-check) |
| `deniedMcpServers` | No servers blocked | No servers blocked | Matching servers blocked |

See [Invalid entries in managed settings](/docs/en/managed-settings#invalid-entries-in-managed-settings) for what happens when an entry fails schema validation.

#### How `serverName` entries match

A `serverName` entry matches the user-assigned label exactly, with no wildcards.

> [!WARNING]
>
> A `serverName` entry, in either list, is not a security control. A user can name any server `github`. For claude.ai connectors, the entry matches the display name, which can change. To limit which servers can run, use `serverCommand` and `serverUrl` entries in a [managed allowlist](#restrict-the-allowlist-to-managed-settings-only).

The `serverName` validation differs between the two lists:

* In `deniedMcpServers`, `serverName` accepts any non-empty string without leading or trailing whitespace, so you can block [claude.ai connectors](/docs/en/mcp#use-mcp-servers-from-claude-ai) by their display name. For example, `{ "serverName": "claude.ai Slack" }` blocks the Slack connector listed under that exact name.
* In `allowedMcpServers`, `serverName` is limited to letters, numbers, hyphens, and underscores. Use `serverUrl` to allowlist a claude.ai connector Claude Code fetches itself; for connectors a cloud host delivers to self-hosted sessions, use the entries listed under [Connector traffic leaves your network](/docs/en/self-hosted-environments-deploy#connector-traffic-leaves-your-network) instead.

To turn off all the claude.ai connectors Claude Code fetches itself, see [`disableClaudeAiConnectors`](/docs/en/mcp#disable-claude-ai-connectors).

#### How `serverCommand` entries match

A `serverCommand` entry holds the command and its arguments as one array, as in `{ "serverCommand": ["npx", "-y", "@modelcontextprotocol/server-filesystem", "."] }`. Claude Code compares that array with the command and arguments in the server's configuration:

* **Commands match exactly.** Every argument, in order. The entry `["npx", "-y", "@modelcontextprotocol/server-filesystem", "."]` doesn't match either of these commands:
  * `["npx", "@modelcontextprotocol/server-filesystem", "."]`, which drops `-y`
  * `["npx", "-y", "@modelcontextprotocol/server-filesystem", ".", "--flag"]`, which adds an argument
* **The `env` block isn't compared.** `["node", "server.js"]` matches a server that runs that command with any `env` values. Some environment variables change what `node` loads at startup. To set the `env` values yourself, define the server in [`managed-mcp.json`](#exclusive-control-with-managed-mcp-json).

A `serverCommand` entry in `deniedMcpServers` blocks only the exact command it lists, so the same server still loads with a different command. To limit which servers can run, add each local server you allow to `allowedMcpServers` by command and each remote one by URL, then [restrict the allowlist to managed settings](#restrict-the-allowlist-to-managed-settings-only).

Some servers [skip the allowlist check](#servers-that-skip-the-allowlist-check). The allowlist also doesn't filter claude.ai connectors in the desktop app's local and SSH sessions. In cloud sessions, a connector can have a different URL that your `serverUrl` entry doesn't match. See [How connectors reach Claude Code](/docs/en/mcp#how-connectors-reach-claude-code).

#### How `serverUrl` entries match

URLs support `*` wildcards, including `*` as the whole scheme. Hostname matching is case-insensitive and ignores a trailing FQDN dot, so `https://Mcp.Example.com/*` matches `https://mcp.example.com/api`. Paths stay case-sensitive. If you give no port, how you write the hostname decides whether the pattern matches only the scheme's default port or every port:

* **Hostname written out in full**: the default port only, 443 for `https` and 80 for `http`
* **Hostname with a `*` in it**: every port

The table shows what common patterns allow:

| Pattern | Allows |
| :- | :- |
| `https://mcp.example.com/*` | All paths on a specific domain, on port 443 only |
| `https://mcp.example.com` | Also all paths on that domain, on port 443 only. A pattern with no path matches any path |
| `https://mcp.example.com:8443/*` | All paths on that domain, on port 8443 only |
| `https://mcp.example.com:*/*` | All paths on that domain, on any port, 443 included |
| `https://*.example.com/*` | Any subdomain of `example.com`, on any port |
| `http://localhost:*/*` | Any port on localhost |
| `*://mcp.example.com/*` | Any scheme to a specific domain, each scheme on its default port only |

Entries in `deniedMcpServers` match ports the same way, so choose an entry for `staging.example.com` by the ports and schemes you need to block:

* `https://staging.example.com/*`: blocks `https` servers on that host on port 443 only, so it doesn't block a server at `https://staging.example.com:8443/api`
* `https://staging.example.com:*/*`: blocks `https` servers on that host on every port
* `*://staging.example.com:*/*`: blocks that host over any scheme and on any port

#### Environment variables in `serverCommand` and `serverUrl` entries

`serverCommand` and `serverUrl` values expand before matching. Both the policy entry and the server's configured value go through [`${VAR}` and `${VAR:-default}` expansion](/docs/en/mcp#environment-variable-expansion-in-mcp-json). An entry written as `["${HOME}/bin/server"]` matches a `.mcp.json` server that uses either the same reference or the expanded path.

The two sides read different environments:

* **The server's configured value**: expands from the live process environment, like the rest of `.mcp.json`
* **A policy entry**: expands from a pinned environment, so a variable set by a project or user settings file can't change what an allowlist entry means

Because a policy entry still depends on the launching shell's value for any variable it references, use literal URLs and commands for entries you rely on for enforcement.

On Windows, reference an environment variable that is set there, such as `${USERPROFILE}` instead of `${HOME}`.

The two lists expand differently:

| Entry list | Expands from | Expansion that would change a URL entry's scheme, host, or path scope |
| - | - | - |
| `allowedMcpServers` | The environment Claude Code started with, plus `env` values from managed settings | Claude Code ignores the entry |
| `deniedMcpServers` | The same, and a variable with no startup value and no `:-default` fills from settings files outside the repository, such as user or managed settings, which only ever widens what the entry matches | The entry still matches |

The pinned environment and the rules in this table require Claude Code v2.1.219 or later.

### How a server is evaluated

Before loading a server, including one from `managed-mcp.json`, Claude Code runs the three checks below in order. It runs them again when a user reconnects a server or turns a disabled one back on in `/mcp`. For the desktop app's connectors, see [How connectors reach Claude Code](/docs/en/mcp#how-connectors-reach-claude-code). Other in-process `type: "sdk"` servers, which the app that started the session registers, skip all three checks.

1. **Merge the lists.** Allowlist entries from every settings scope combine. If you set `allowManagedMcpServersOnly` to `true` in managed settings, allowlists outside managed settings don't count. If you use more than one managed source, see [Keys read from every admin source](/docs/en/managed-settings#keys-read-from-every-admin-source) for which sources supply the managed allowlist and denylist.
2. **Check the denylist.** A server that matches a `deniedMcpServers` entry in managed settings, user settings, or the `--settings` flag is blocked. It stays blocked even if it's on the allowlist.
3. **Check the allowlist.** [Some servers skip this check](#servers-that-skip-the-allowlist-check). If an `allowedMcpServers` list is set, what the server must match depends on its type, shown in the table below.

| Server type | Allowed when it matches |
| :- | :- |
| Remote (HTTP or SSE) | A `serverUrl` entry. A `serverName` match counts only when the allowlist contains no `serverUrl` entries |
| Stdio | A `serverCommand` entry. A `serverName` match counts only when the allowlist contains no `serverCommand` entries |

#### Servers that skip the allowlist check

Servers that skip the allowlist check include these groups, in addition to in-process `type: "sdk"` servers:

* The organization's own servers: every `managedMcpServers` entry, and any `managed-mcp.json` entry whose values use no `${VAR}` expansion outside `env`.
* Some built-in servers, such as the `ide` server Claude Code connects to in a running VS Code or JetBrains IDE, and Claude in Chrome in terminal sessions.
* A [Claude Tag](/docs/en/claude-tag) session's Slack tools: the servers it uses to read the thread and post its replies load without an allowlist entry.
* On a self-hosted runner, the `claude-code-remote` server, which loads with [only its repository tools](/docs/en/self-hosted-environments-configuration#turn-off-built-in-session-tools) when no entry matches it.

On v2.1.337 or later, the `claude-artifacts` server that Claude uses to publish [artifacts](/docs/en/artifacts) can also load without an allowlist entry. If you add that server to the denylist, Claude might still publish with the built-in [`Artifact` tool](/docs/en/tools-reference). To stop Claude from publishing artifacts, [turn them off for your organization](/docs/en/artifacts#enable-or-disable-artifacts).

For the versions that changed which `managed-mcp.json` servers are checked, and how to keep one from loading, see [How allowlists and denylists apply to the managed set](#how-allowlists-and-denylists-apply-to-the-managed-set).

### Example configuration

The configuration below sets up an allowlist with a denylist. The highlighted lines change how the rest of the list is evaluated, and the callouts after the block explain each one:

```json {3,5,11} theme={null}
{
  "allowedMcpServers": [
    { "serverUrl": "https://api.githubcopilot.com/*" },
    { "serverUrl": "https://mcp.sentry.dev/*" },
    { "serverCommand": ["npx", "-y", "@modelcontextprotocol/server-filesystem", "."] },
    { "serverCommand": ["python", "/usr/local/bin/approved-server.py"] },
    { "serverUrl": "https://mcp.example.com/*" },
    { "serverUrl": "https://*.internal.example.com/*" }
  ],
  "deniedMcpServers": [
    { "serverName": "dangerous-server" },
    { "serverCommand": ["python", "/usr/local/bin/unapproved-server.py"] },
    { "serverUrl": "https://*.untrusted.example.com/*" }
  ]
}
```

* **Line 3**: the first `serverUrl` entry. Once one exists, every remote server must match a URL pattern, so a user can't get an unlisted remote server through by giving it an allowed name.
* **Line 5**: the first `serverCommand` entry. Same effect for stdio servers, so every local server must match a listed command exactly.
* **Line 11**: a `serverName` entry in the denylist. With the entry in managed settings, a server named `dangerous-server` is blocked on its name alone.

A `serverName` entry in this allowlist would never match anything, since both transport types already have stricter entries.

The accordions below walk through how a server is evaluated against other allowlist and denylist combinations.

> [accordion] URL-only allowlist
>
> ```json theme={null}
> {
>   "allowedMcpServers": [
>     { "serverUrl": "https://mcp.example.com/*" },
>     { "serverUrl": "https://*.internal.example.com/*" }
>   ]
> }
> ```
>
> | Server | Result |
> | :- | :- |
> | HTTP server at `https://mcp.example.com/api` | Allowed: matches URL pattern |
> | HTTP server at `https://api.internal.example.com/mcp` | Allowed: matches wildcard subdomain |
> | HTTP server at `https://external.example.com/mcp` | Blocked: doesn't match any URL pattern |
> | Stdio server with any command | Blocked: no name or command entries to match |

> [accordion] Command-only allowlist
>
> ```json theme={null}
> {
>   "allowedMcpServers": [
>     { "serverCommand": ["npx", "-y", "@modelcontextprotocol/server-filesystem", "."] }
>   ]
> }
> ```
>
> | Server | Result |
> | :- | :- |
> | Stdio server with `["npx", "-y", "@modelcontextprotocol/server-filesystem", "."]` | Allowed: matches command |
> | Stdio server with `["node", "server.js"]` | Blocked: doesn't match command |
> | HTTP server named `my-api` | Blocked: no name entries to match |

> [accordion] Mixed name and command allowlist
>
> ```json theme={null}
> {
>   "allowedMcpServers": [
>     { "serverName": "github" },
>     { "serverCommand": ["npx", "-y", "@modelcontextprotocol/server-filesystem", "."] }
>   ]
> }
> ```
>
> | Server | Result |
> | :- | :- |
> | Stdio server named `local-tool` with `["npx", "-y", "@modelcontextprotocol/server-filesystem", "."]` | Allowed: matches command |
> | Stdio server named `local-tool` with `["node", "server.js"]` | Blocked: command entries exist but doesn't match |
> | Stdio server named `github` with `["node", "server.js"]` | Blocked: stdio servers must match commands when command entries exist |
> | HTTP server named `github` | Allowed: matches name |
> | HTTP server named `other-api` | Blocked: name doesn't match |

> [accordion] Name-only allowlist
>
> ```json theme={null}
> {
>   "allowedMcpServers": [
>     { "serverName": "github" },
>     { "serverName": "internal-tool" }
>   ]
> }
> ```
>
> | Server | Result |
> | :- | :- |
> | Stdio server named `github` with any command | Allowed: no command restrictions |
> | Stdio server named `internal-tool` with any command | Allowed: no command restrictions |
> | HTTP server named `github` | Allowed: matches name |
> | Any server named `other` | Blocked: name doesn't match |

> [accordion] Allowlist with denylist override
>
> ```json theme={null}
> {
>   "allowedMcpServers": [
>     { "serverUrl": "https://*.example.com/*" }
>   ],
>   "deniedMcpServers": [
>     { "serverUrl": "https://staging.example.com/*" }
>   ]
> }
> ```
>
> | Server | Result |
> | :- | :- |
> | HTTP server at `https://mcp.example.com/api` | Allowed: matches allowlist URL pattern, no denylist match |
> | HTTP server at `https://staging.example.com/api` | Blocked: matches both, but the denylist takes precedence |
> | HTTP server at `https://staging.example.com:8443/api` | Allowed: matches allowlist URL pattern, [no denylist match on this port](#how-serverurl-entries-match) |
> | HTTP server at `https://other.com/mcp` | Blocked: doesn't match the allowlist |

### Restrict the allowlist to managed settings only

To make the managed allowlist the only one that applies, set `allowManagedMcpServersOnly` in the managed settings file:

```json theme={null}
{
  "allowManagedMcpServersOnly": true,
  "allowedMcpServers": [
    { "serverUrl": "https://api.githubcopilot.com/*" },
    { "serverUrl": "https://*.internal.example.com/*" }
  ]
}
```

Users can still block servers with `deniedMcpServers` entries in their user settings.

### How managed lists apply to servers users add to Claude Desktop

By default, Claude Desktop checks your users' `claude_desktop_config.json` servers and desktop extensions against your managed `allowedMcpServers` and `deniedMcpServers` lists in local [Code tab](/docs/en/desktop) sessions, but not in Chat or Cowork. Requires Claude Desktop v5.1231.0 or later.

To also check `claude_desktop_config.json` servers in Chat and Cowork, or to apply only the denylist in local Code tab sessions, set the [`desktopMcpServersListScope` setting](/docs/en/settings-reference#desktopmcpserverslistscope).

To make your lists cover these servers, do both of these:

* To allow a server, [match it](#how-a-server-is-evaluated) with a `serverCommand` entry, or with a `serverName` entry if your allowlist has no `serverCommand` entries. To deny one, use either type of entry
* Set your lists and [`allowManagedMcpServersOnly`](#restrict-the-allowlist-to-managed-settings-only) in the managed settings source that [ranks highest](/docs/en/managed-settings#how-claude-code-combines-managed-sources). Claude Desktop doesn't read them from a [`policyHelper`](/docs/en/settings-reference#policyhelper) or a gateway policy

A session that starts before Claude Desktop fetches [server-managed](/docs/en/server-managed-settings) lists can get servers that those lists block.

## How restrictions appear to users

For what users see at startup when `managed-mcp.json` is deployed and the session also has `--mcp-config` servers, see [Exclusive control with managed-mcp.json](#exclusive-control-with-managed-mcp-json).

The following table shows what users see in other cases:

| Restriction | What the user sees |
| :- | :- |
| `managed-mcp.json` is present and the user runs `claude mcp add` | `Cannot add MCP server: enterprise MCP configuration is active and has exclusive control over MCP servers` |
| `managed-mcp.json` is present and a user who could otherwise run Claude in Chrome runs `claude --chrome` | Claude Code exits at startup with `Claude in Chrome is blocked by your organization's managed MCP configuration (managed-mcp.json). An administrator can allow it with allowClaudeInChromeWithManagedMcp in device policy.` |
| The server is on a denylist and the user runs `claude mcp add` | `Cannot add MCP server "<name>": server is explicitly blocked by enterprise policy` |
| The server isn't on the allowlist and the user runs `claude mcp add` | `Cannot add MCP server "<name>": not allowed by enterprise policy` |
| [`strictPluginOnlyCustomization`](/docs/en/settings-reference#strictpluginonlycustomization) is `true` or includes `mcp`, and the user runs `claude mcp add` | [`Cannot add MCP server: your organization's managed settings allow only MCP servers that plugins provide`](/docs/en/errors#cannot-add-mcp-server-when-managed-settings-allow-only-plugin-servers) |
| The **Allow local MCP servers** switch is off in the [Enterprise Admin Console](https://claude.com/docs/third-party/claude-desktop/admin-console-claude-code) and the user runs `claude mcp list` on Claude Code v2.1.335 or later | `Your organization blocks MCP servers that run on this computer unless your admin allows them.` |
| The user runs `claude mcp remove` on a server from `managedMcpServers` | `MCP server "<name>" is provided by your organization (managed settings) and cannot be removed locally.` |
| `managed-mcp.json` takes effect while a terminal session is open | A notice that begins `Your organization now manages MCP servers on this computer` |
| A previously configured server is blocked by policy when Claude Code starts | The server is missing from `/mcp` and `claude mcp list` |
| A server becomes blocked while a session is running, and the user selects **Reconnect** or turns it back on in `/mcp` | [`MCP server <name> is blocked by enterprise managed policy`](/docs/en/errors#mcp-server-is-blocked-by-enterprise-managed-policy) |

When a server silently disappears, the user gets no signal that policy is the reason, so tell affected users which servers are blocked when you roll out a new restriction.

## Monitor MCP usage

When you configure [OpenTelemetry export](/docs/en/monitoring-usage), Claude Code can record which MCP servers and tools users invoke. Set `OTEL_LOG_TOOL_DETAILS=1` to include MCP server and tool names in tool events and on the [cost and token counters](/docs/en/monitoring-usage#cost-counter), then aggregate them in your collector to see which servers your users actually connect to. See [Monitoring](/docs/en/monitoring-usage) to set up the exporter and for the full event schema.

## Configuration summary

Every file and setting this page covers, what it controls, and how to deliver it:

| Surface | What it controls | Where it lives | How to deliver |
| :- | :- | :- | :- |
| `managed-mcp.json` | Fixed server set, exclusive control | System path: `/Library/Application Support/ClaudeCode/`, `/etc/claude-code/`, or `C:\Program Files\ClaudeCode\` | MDM, GPO, fleet management, or any process with administrator privileges. Cannot be set through server-managed settings |
| `managedMcpServers` | Remote servers provided to every user alongside their own | Managed settings sources only; the setting has no effect elsewhere | A [managed settings source](/docs/en/admin-setup#decide-how-settings-reach-devices): server-managed settings, a gateway policy, `managed-settings.json`, MDM profile, or HKLM registry |
| `allowedMcpServers` | Allowlist of permitted servers | Any [settings scope](/docs/en/settings#where-settings-live); [How a server is evaluated](#how-a-server-is-evaluated) says how lists from several scopes and managed sources combine | For enforcement, a [managed settings source](/docs/en/admin-setup#decide-how-settings-reach-devices): server-managed settings, `managed-settings.json`, MDM profile, or registry |
| `deniedMcpServers` | Denylist of blocked servers | Any settings scope; [How a server is evaluated](#how-a-server-is-evaluated) says how lists from several scopes and managed sources combine | Same as `allowedMcpServers` |
| `allowManagedMcpServersOnly` | Locks the allowlist to managed sources only | Managed settings sources only; [Keys read from every admin source](/docs/en/managed-settings#keys-read-from-every-admin-source) says which managed sources can turn it on. The setting has no effect in other scopes | Same as `allowedMcpServers` |
| `desktopMcpServersListScope` | [Where the two lists apply](#local-servers-in-claude-desktop) to servers users add to Claude Desktop | Managed settings sources only; its [reference entry](/docs/en/settings-reference#desktopmcpserverslistscope) says which | Same as `allowedMcpServers` |
| `allowClaudeInChromeWithManagedMcp` | Lets the built-in Claude in Chrome server run alongside `managed-mcp.json` | Managed settings on the device only: an MDM profile, the HKLM registry, or `managed-settings.json`. Server-managed settings and user-writable sources have no effect | MDM, GPO, fleet management, or any process with administrator privileges |
| `allowAllClaudeAiMcps` | Loads the claude.ai connectors Claude Code fetches itself alongside `managed-mcp.json`. [A `managed-mcp.json` on the host that runs a cloud session still suppresses that session's connectors](#allow-claude-ai-connectors-alongside-the-managed-set) | Managed settings sources only; the setting has no effect elsewhere | Same as `allowedMcpServers` |

## Related resources

* [Decide what to enforce](/docs/en/admin-setup#decide-what-to-enforce): MCP restrictions alongside permission rules, sandboxing, and the other admin controls
* [Connect Claude Code to tools via MCP](/docs/en/mcp): the full MCP reference, including transports, scopes, and authentication
* [Settings](/docs/en/settings): the settings hierarchy and how managed settings take precedence
* [Server-managed settings](/docs/en/server-managed-settings): deliver `allowedMcpServers` and `deniedMcpServers` from the claude.ai admin console
* [Security](/docs/en/security): the threat model these controls defend against
* [Claude Enterprise Administrator Guide](https://claude.com/resources/tutorials/claude-enterprise-administrator-guide): SSO, SCIM, seat management, and rollout playbook