# Deploy managed settings
Source: https://code.claude.com/docs/en/managed-settings

Deploy managed settings to every developer's machine: delivery mechanisms per OS, how Claude Code combines managed sources, and how to verify enforcement.

Managed settings are the settings your organization deploys to every developer's machine. Claude Code applies them above every other level, so no user, project, local, or `--settings` value overrides them, apart from a few [security-sensitive exceptions](/docs/en/settings#exceptions-to-managed-settings-precedence) where a stricter value from a lower level still counts.

This page is for the administrator who deploys managed settings or debugs why one isn't applying. To decide what to enforce, start with the [Decide what to enforce](/docs/en/admin-setup#decide-what-to-enforce) table. For the claude.ai console path, see [Server-managed settings](/docs/en/server-managed-settings). For which file a developer's own values go in, see [Settings](/docs/en/settings).

## Deploy a managed settings file

This is the quickest way to put a policy on each machine: a `managed-settings.json` file. If you haven't picked how to deliver managed settings yet, or your devices are under MDM or developers run cloud sessions, read [Choose a delivery mechanism](#choose-a-delivery-mechanism) first.

**1. Write managed-settings.json**

Write a `managed-settings.json` file that contains the keys you've decided to enforce, in the same JSON shape as `settings.json`. The [Decide what to enforce](/docs/en/admin-setup#decide-what-to-enforce) table lists the keys behind each control, and each entry in the [settings reference](/docs/en/settings-reference) says whether a managed source can set it.

This file adds two [`Read` deny rules](/docs/en/permissions#read-and-edit) and turns off `bypassPermissions` mode. It also limits which [permission rules](/docs/en/settings-reference#allowmanagedpermissionrulesonly) from user, project, and local files and from `--allowedTools` apply:

```json managed-settings.json theme={null}
{
  "permissions": {
    "deny": [
      "Read(./.env)",
      "Read(./secrets/**)"
    ],
    "disableBypassPermissionsMode": "disable"
  },
  "allowManagedPermissionRulesOnly": true
}
```

With `Read` rules alone, programs such as [scripts](/docs/en/permissions#what-read-and-edit-rules-cover) and [MCP servers](/docs/en/permissions#limit-file-access-through-mcp-servers) can still open the denied files. To limit which MCP servers your developers can run, [set a managed MCP allowlist](/docs/en/managed-mcp#restrict-the-allowlist-to-managed-settings-only).

For a fuller example that shows the shape of more managed keys, including the login method, models, MCP servers, and marketplaces, see [An organization's managed settings](/docs/en/settings-example#an-organizations-managed-settings).

**2. Place the file on each machine**

Save the file as `managed-settings.json` in the system directory for the operating system, using whatever tooling already places files on your fleet:

* **macOS**: `/Library/Application Support/ClaudeCode/managed-settings.json`
* **Linux and WSL**: `/etc/claude-code/managed-settings.json`
* **Windows**: `C:\Program Files\ClaudeCode\managed-settings.json`

**3. Confirm the policy applied**

On one machine, run `/status` inside Claude Code in a terminal.

When the file applies, the output lists it as a setting source:

```text theme={null}
Setting sources: Enterprise managed settings (file)
```

If the file is listed, roll out to the rest of the fleet. Otherwise, see [Check that a policy is in force](#check-that-a-policy-is-in-force).

## Choose a delivery mechanism

The file in the steps above is one of four ways to get managed settings onto a machine. Every mechanism carries the same policy keys as a `settings.json` file, so the [settings reference](/docs/en/settings-reference) applies to all of them. A few keys are tied to particular sources, and each entry's Scope line says which:

* **Delivery controls**: [`policyHelper`](/docs/en/settings-reference#policyhelper), [`wslInheritsWindowsSettings`](/docs/en/settings-reference#wslinheritswindowssettings), and [`managedSourcesBehavior`](/docs/en/settings-reference#managedsourcesbehavior)
* **Gateway login keys**: [`forceLoginGatewayUrl`](/docs/en/settings-reference#forcelogingatewayurl), [`gatewayInternalNetworks`](/docs/en/settings-reference#gatewayinternalnetworks), [`inferenceIdpOidc`](/docs/en/settings-reference#inferenceidpoidc), and the `"gateway"` value of [`forceLoginMethod`](/docs/en/settings-reference#forceloginmethod)
* **Sign-in keys**: [`enforceAnthropicSignIn`](/docs/en/settings-reference#enforceanthropicsignin) and [`allowedAdminConsoleOrgUUIDs`](/docs/en/settings-reference#allowedadminconsoleorguuids)

With a managed settings file or an MDM profile, everyone it reaches gets one policy. To give one group of developers a different policy, deploy a different file or profile to that group. On an Enterprise plan, you can also [give each group its own configuration](/docs/en/server-managed-settings#give-groups-different-settings) in server-managed settings. A self-hosted [Claude apps gateway](/docs/en/claude-apps-gateway) delivers managed settings per IdP group.

When more than one mechanism delivers a policy to the same machine, Claude Code by default uses one and ignores the others. [How Claude Code combines managed sources](#how-claude-code-combines-managed-sources) gives the order and the opt-in that applies every source.

The MDM and file rows are together called endpoint-managed settings, because the policy is stored on the developer's device, as opposed to the server-managed row, where Claude Code fetches it.

The following table compares the mechanisms by how you deliver them, when Claude Code reads them, and when each one fits:

| Mechanism | How you deliver it | When Claude Code reads it | Use it when |
| :- | :- | :- | :- |
| [Server-managed settings](/docs/en/server-managed-settings) | In the claude.ai admin console, or on a self-hosted [Claude apps gateway](/docs/en/claude-apps-gateway) | Fetched at startup and polled hourly; see [changes that need approval](#where-and-when-a-policy-applies) | You want one place to change policy for a claude.ai organization without touching each machine |
| MDM or OS-level policy | As a macOS configuration profile or a Windows `HKLM` registry value, through Jamf, Intune, Group Policy, or a similar tool; see [where each mechanism stores the policy](#where-each-mechanism-stores-the-policy) | Read at startup and checked for changes every 30 minutes | You already manage devices with MDM or Group Policy |
| File-based | As `managed-settings.json` in a system directory on each machine; see [where each mechanism stores the policy](#where-each-mechanism-stores-the-policy) | Read at startup and reloaded when a file changes | Machines without MDM, Linux hosts, or images you build yourself |
| HKCU registry | As a Windows `HKCU` registry value; see [where each mechanism stores the policy](#where-each-mechanism-stores-the-policy) | Read at startup and checked for changes every 30 minutes; see [when Claude Code selects it](#how-claude-code-combines-managed-sources) | You can't write the machine-level `HKLM` key |

Starter templates for Jamf, Iru, Intune, and Group Policy are in the [MDM examples repository](https://github.com/anthropics/claude-code/tree/main/examples/mdm).

If your organization has the [HIPAA configuration](/docs/en/hipaa-setup#deploy-managed-settings) applied, see `settings-hipaa.json` and `README-hipaa.md` in the [settings examples repository](https://github.com/anthropics/claude-code/tree/main/examples/settings) for a fuller `managed-settings.json` with sandboxing, a network allowlist, credential protections, and local data retention.

For managed MCP servers, which you deploy alongside any of these through `managed-mcp.json` or provide through the [`managedMcpServers`](/docs/en/settings-reference#managedmcpservers) key, see [Managed MCP configuration](/docs/en/managed-mcp).

### Where and when a policy applies

A deployed policy reaches the developer's sessions as follows:

* **Surfaces**: on the developer's machine, the terminal, the VS Code and JetBrains extensions, the desktop app's Code tab, and [Agent SDK](/docs/en/agent-sdk/typescript) sessions read all of these sources. Agent SDK sessions load managed settings even when `settingSources` excludes the user, project, and local files.
* **Cloud sessions**: a session in an Anthropic-hosted environment doesn't read a device's MDM profile or file, so policy for it has to come from server-managed settings. A session in a [self-hosted environment](/docs/en/self-hosted-environments) also reads the managed settings file in its runner image, by default only when server-managed settings deliver no policy key, apart from the [keys Claude Code reads from every admin source](#keys-read-from-every-admin-source). [How Claude Code combines managed sources](#how-claude-code-combines-managed-sources) covers the opt-in that applies both.
* **Claude Tag sessions**: [Claude Tag](https://claude.com/docs/claude-tag/overview) sessions run in cloud environments but don't receive server-managed settings. In a [self-hosted environment](/docs/en/self-hosted-environments), they still read the managed settings file in the runner image. Configure Claude Tag itself in the [Claude Tag admin settings](https://claude.com/docs/claude-tag/admins/customize).
* **Cowork sessions**: [Cowork](https://claude.com/docs/cowork/overview) in the Claude Desktop app runs its sessions on Claude Code. In a Cowork session, Claude Code never fetches server-managed settings from the claude.ai admin console, even when the user signs in with a Team or Enterprise account, so which policy applies depends on where the session runs:

  * **On the user's machine**: by default, Claude Code in a Cowork session reads the MDM or OS-level policy and the managed settings file on that device, so deploy policy there.
  * **In a full VM sandbox**: when your Claude Desktop managed configuration sets [`requireCoworkFullVmSandbox`](https://claude.com/docs/third-party/claude-desktop/configuration#requirecoworkfullvmsandbox), Claude Code runs inside a virtual machine where the device's MDM policy and managed settings file aren't present.
  * **Remote Cowork sessions**: these run on Anthropic-managed VMs, where Claude Code has no device policy to read.

  In each case, claude.ai applies the admin console's [`strictKnownMarketplaces`](/docs/en/settings-reference#strictknownmarketplaces) and [`blockedMarketplaces`](/docs/en/settings-reference#blockedmarketplaces) lists when anyone adds a marketplace from a git repository on claude.ai or from Cowork's **Customize** or **Plugins** page. [How restrictions work](/docs/en/plugins/org#restrict-what-users-can-install) describes that check. The [surface coverage](/docs/en/model-config#surface-coverage) table compares Cowork with the other surfaces.

  If you set [`browserExternalPageTools`](/docs/en/settings-reference#browserexternalpagetools) or [`disableBrowserExternalNavigation`](/docs/en/settings-reference#disablebrowserexternalnavigation), you also [restrict the desktop app's built-in browser](/docs/en/desktop#external-browsing-settings-also-apply-to-cowork-and-chat) in chat and in local, full VM sandbox, and remote Cowork sessions. The desktop app reads these two keys itself, separately from Claude Code, from the admin console or the device's MDM policy or managed settings file.
* **Running sessions**: most changes reach a running session on the schedule in the [delivery mechanism table](#choose-a-delivery-mechanism), without a restart.
  * Changes to [`forceRemoteSettingsRefresh`](/docs/en/settings-reference#forceremotesettingsrefresh), [`requiredMinimumVersion`](/docs/en/settings-reference#requiredminimumversion), [some server-managed settings](/docs/en/server-managed-settings#fetch-and-caching-behavior), and [some user-editable keys](/docs/en/settings#when-edits-take-effect) take effect at the next session start.
  * A new or changed [`policyHelper`](/docs/en/settings-reference#policyhelper) entry takes effect at the next launch. If server-managed settings shadow the helper at that launch, the helper runs as soon as a fetch reports those settings removed.
* **Changes that need approval**: a server-managed change that [needs approval](/docs/en/server-managed-settings#security-approval-dialogs), such as a hook or an `env` variable, waits for the developer's approval when Claude Code asks for it. [Security approval dialogs](/docs/en/server-managed-settings#security-approval-dialogs) lists sessions that apply the change without asking.

### Where each mechanism stores the policy

The keys are the same everywhere, but each mechanism stores them in a different place and shape:

* **Server-managed**: Anthropic's servers, or your gateway, hold the policy. Claude Code keeps a local cache that it [can apply at startup](/docs/en/server-managed-settings#fetch-and-caching-behavior).
* **macOS configuration profile**: the `com.anthropic.claudecode` managed preferences domain. Use the same top-level keys as `managed-settings.json`, with nested settings as dictionaries and lists as plist arrays.
* **Windows HKLM registry**: the JSON as a `REG_SZ` or `REG_EXPAND_SZ` value named `Settings` under `HKLM\SOFTWARE\Policies\ClaudeCode`.
* **File-based**: `managed-settings.json`, an optional `managed-settings.d/` directory, and `managed-mcp.json` in the system directory: `/Library/Application Support/ClaudeCode/` on macOS, `/etc/claude-code/` on Linux and WSL, and `C:\Program Files\ClaudeCode\` on Windows. Claude Code doesn't read the legacy Windows path `C:\ProgramData\ClaudeCode\managed-settings.json`.

  You can deploy any of these files as a symbolic link, and Claude Code reads the file the link leads to. The policy still applies when the link leads outside the system directory or Claude Code can't confirm that it stays inside. A warning naming the file then appears in `/status` and `claude doctor`. To clear the warning, point the link at a target inside the system directory.
* **Windows HKCU registry**: the same `Settings` value under `HKCU\SOFTWARE\Policies\ClaudeCode`.

### Split a file-based policy across teams

If several teams own parts of one policy, put each part in its own file in `managed-settings.d/`, next to `managed-settings.json` in the same system directory, instead of editing one shared file.

Claude Code merges `managed-settings.json` first, then every `*.json` file in the directory in alphabetical order. Name the files with numeric prefixes to control the order, such as `10-telemetry.json` and `20-security.json`. Claude Code ignores hidden files and files that don't end in `.json`.

When two files set the same key, Claude Code combines them by these rules:

* **Single values**, such as `"model": "opus"` or `"cleanupPeriodDays": 7`: the later file's value replaces the earlier one
* **Lists**, such as `permissions.deny` or `sandbox.network.allowedDomains`: the two lists combine, with duplicates removed
* **Nested blocks**, such as `env` or `sandbox`: the two blocks merge key by key, and each key inside follows these same rules
* **`fallbackModel`**: the later chain replaces the earlier one whole
* **[`extraKnownMarketplaces`](/docs/en/settings-reference#extraknownmarketplaces) and [`managedMcpServers`](/docs/en/settings-reference#managedmcpservers)**: a later entry with the same name replaces the earlier one whole
* **[`modelPicker`](/docs/en/settings-reference#modelpicker)**: the later lineup replaces the earlier one whole

## How Claude Code combines managed sources

If you set your provider or gateway at claude.ai under [**Organization settings > Desktop 3P**](https://claude.ai/admin-settings/desktop-deployment), first read [which settings take priority](https://claude.com/docs/third-party/claude-desktop/admin-console-claude-code#which-settings-take-priority) in the Enterprise Admin Console guide.

When your organization delivers more than one managed source to the same machine, the [`managedSourcesBehavior`](/docs/en/settings-reference#managedsourcesbehavior) key decides what Claude Code does with the others:

* **`"first-wins"`, the default**: Claude Code selects one source by rank and ignores lower-ranked sources, apart from the keys in [Keys read from every admin source](#keys-read-from-every-admin-source). Run `/status` to [see the source it used and the ones it skipped](#read-the-source-in-/status).
* **`"merge"`**: Claude Code applies every admin source that delivers a policy key and [combines them](#compose-every-managed-source). Requires Claude Code v2.1.242 or later.

Both settings rank the sources the same way. These terms recur in this section:

* **Policy key**: any settings key other than the two control keys, [`wslInheritsWindowsSettings`](/docs/en/settings-reference#wslinheritswindowssettings) and [`managedSourcesBehavior`](/docs/en/settings-reference#managedsourcesbehavior).
* **Admin source**: one of the first three sources below. The HKCU registry is user-writable and isn't one.

Under `"first-wins"`, Claude Code first checks the highest-ranked source that delivers a policy key. It can select a lower-ranked source when the higher one's policy keys are all [invalid](#find-entries-claude-code-dropped) or set to `{}`, or when server-managed settings contain only keys it doesn't recognize.

Claude Code checks the sources in this order, highest priority first:

1. Remote settings, delivered from claude.ai as [server-managed settings](/docs/en/server-managed-settings) or by a [Claude apps gateway](/docs/en/claude-apps-gateway). If you set a provider or `ANTHROPIC_BASE_URL`, [check the fetch outcome on a machine](/docs/en/server-managed-settings#verify-settings-delivery) to see whether Claude Code skips this source
2. MDM or OS-level policies: the macOS plist or the HKLM registry key
3. Managed settings files, `managed-settings.d/*.json` and `managed-settings.json` merged together
4. The HKCU registry, on Windows, and on WSL once the HKLM registry or the Windows managed settings file turns [`wslInheritsWindowsSettings`](/docs/en/settings-reference#wslinheritswindowssettings) on and the HKCU value also sets it. Claude Code selects it only when [no admin document is present above it](#present-admin-documents) and no [host-supplied parent settings](#let-an-embedding-host-add-policy) supply a restrictive key

This diagram shows the ranking, with examples of the cross-source keys Claude Code reads from the first three sources under either setting:

![Diagram showing the four managed settings sources ranked from remote settings at the top through MDM, managed settings files, and the HKCU registry at the bottom. By default Claude Code selects one source by rank; with managedSourcesBehavior set to merge, every admin source with a policy key contributes, combined by kind of key, and the HKCU registry stays out. A side panel shows that cross-source keys such as the sandbox locks, forceRemoteSettingsRefresh, and the per-variable env merge are read from every admin source, which excludes the HKCU registry.](https://mintcdn.com/claude-code/BRQmN0F9WxrhJJw0/images/managed-source-precedence.svg?fit=max\&auto=format\&n=BRQmN0F9WxrhJJw0\&q=85\&s=ba30452487b9286643ba2b0705a29448)

### When an admin document counts as present

In the [ranking of managed sources](#how-claude-code-combines-managed-sources), Claude Code doesn't select the user-writable HKCU registry while an admin document is present above it. A document is present when:

* It sets any policy key to a value other than `null`, even a value Claude Code can't read
* It is a managed settings file or `managed-settings.d` directory that exists but can't be read
* It is an HKLM value that is too large to read
* Outside WSL, it is an HKLM value that Windows denies access to

On WSL, `/etc/claude-code` is user-writable as well, and the [`wslInheritsWindowsSettings`](/docs/en/settings-reference#wslinheritswindowssettings) entry says when the Windows documents stand above it.

### Keys read from every admin source

By default, Claude Code reads most keys only from the [source it selects](#how-claude-code-combines-managed-sources). A lower-ranked MDM policy or managed settings file can still set some keys, including:

* `sandbox.network.allowManagedDomainsOnly` and `sandbox.filesystem.allowManagedReadPathsOnly`: a `true` in any admin source turns the lock on. While a lock is on, Claude Code unions the allowlist it locks, `sandbox.network.allowedDomains` together with `WebFetch(domain:...)` allow rules, or `sandbox.filesystem.allowRead`, across every admin source.
* `allowAllClaudeAiMcps`
* `allowManagedMcpServersOnly`: a `true` in any admin source turns the MCP allowlist lock on. While the lock is on, the managed `allowedMcpServers` list comes from the highest-ranked admin source that sets one.

  The lock blocks servers only when a managed source or [parent settings](#let-an-embedding-host-add-policy) supply an `allowedMcpServers` list. Requires Claude Code v2.1.273 or later
* `deniedMcpServers` and [`disableClaudeAiConnectors`](/docs/en/settings-reference#disableclaudeaiconnectors): an entry or a `true` in any admin source applies. Requires Claude Code v2.1.273 or later
* [`disableDirectMcpSkills`](/docs/en/settings-reference#disabledirectmcpskills): a `true` in any admin source turns off skills from MCP servers other than claude.ai connectors. To turn them on, set `false` in the highest-ranked admin source you use. Claude Code ignores a `false` in the HKCU registry. Skills from MCP servers require Claude Code v2.1.331 or later
* The sandbox binary paths `sandbox.bwrapPath` and `sandbox.socatPath`
* The sandbox `ripgrep` binary, [`sandbox.ripgrep`](/docs/en/settings-reference#sandbox-ripgrep)
* `sandbox.filesystem.disabled` and `sandbox.network.strictAllowlist`
* [`useAutoModeDuringPlan`](/docs/en/settings-reference#useautomodeduringplan), [`syncClaudeAiSkills`](/docs/en/settings-reference#syncclaudeaiskills), and [`syncClaudeAiPlugins`](/docs/en/settings-reference#syncclaudeaiplugins), where a `false` from any admin source turns the behavior off. Each key can only deny:
  * A `false` in the developer's [user or local settings](/docs/en/settings#exceptions-to-managed-settings-precedence) can turn the behavior off on their own machine too
  * For `useAutoModeDuringPlan`, a `false` in a user or local file the developer leaves out with an option such as [`--setting-sources`](/docs/en/cli-reference#cli-flags) doesn't count. Ignoring a left-out file requires Claude Code v2.1.314 or later
* [`enableArtifact`](/docs/en/settings-reference#enableartifact), where a `false` from any admin source turns the [Artifact tool](/docs/en/artifacts) off. A `false` in the developer's user, project, or local settings turns it off too, and no source turns it back on; see [which lower-level values still count](/docs/en/settings#exceptions-to-managed-settings-precedence). Requires Claude Code v2.1.242 or later
* [`maxEffortLevel`](/docs/en/settings-reference#maxeffortlevel), where the lowest cap in any admin source applies. If a developer sets a lower cap in their own settings or with `--settings`, Claude Code applies that one; no source can raise the cap. Requires Claude Code v2.1.267 or later
* A commit-trailer opt-out in `attribution`, or in the deprecated `includeCoAuthoredBy`, from any tier
* [`forceRemoteSettingsRefresh`](/docs/en/server-managed-settings)
* `env`, merged per variable across the admin sources: each variable comes from the highest-priority source that defines it, so lower sources fill in variables the higher ones leave unset. A few variables follow their own rules; [Per-key exceptions across managed sources](/docs/en/server-managed-settings#per-key-exceptions-across-managed-sources) names each one. Requires Claude Code v2.1.223 or later.

[`allowedProviders`](/docs/en/settings-reference#allowedproviders) has its own rule: its entry's Scope note says how a list set on the machine combines with a server-managed one. Requires Claude Code v2.1.285 or later.

To see when a `customHeadersHelper` command in a machine's managed settings takes precedence over server-managed settings, read [that key's Scope note in the settings reference](/docs/en/settings-reference#customheadershelper).

When an admin source sets `allowManagedMcpServersOnly` or an `allowedMcpServers` list and that value isn't the one in force, `/status` and `claude doctor` name that source and key.

#### Which managed source supplies login keys

On a machine with an MDM policy or managed settings file, Claude Code takes the login keys from that policy or file, even for a key [remote settings](#how-claude-code-combines-managed-sources) also set. Settings from the claude.ai admin console are remote settings, so set login keys such as [`forceLoginOrgUUID`](/docs/en/settings-reference#forceloginorguuid) in the MDM policy or file.

If a machine has both an MDM policy and a managed settings file, use the MDM policy. When Claude Code [would select that policy over the file](#how-claude-code-combines-managed-sources), it ignores login keys in the file, [even under `managedSourcesBehavior: "merge"`](#compose-every-managed-source).

The login keys are:

* `forceLoginOrgUUID` and `forceLoginMethod` set to `"claudeai"` or `"console"`: if the policy or file omits either key, the value in remote settings applies. Until every client runs v2.1.299 or later, set the keys in [server-managed settings](/docs/en/server-managed-settings) from claude.ai as well
* The [gateway login keys](#choose-a-delivery-mechanism): Claude Code doesn't use a value in remote settings for the gateway sign-in
* [`allowedAdminConsoleOrgUUIDs`](/docs/en/settings-reference#allowedadminconsoleorguuids): Claude Code ignores a value in remote settings

When a [policy helper](#compute-the-policy-with-a-helper-program) [outputs managed settings](/docs/en/settings-reference#write-the-helper-output), that output replaces most settings in the policy or file. If you use one, copy the values of these login keys into its output so that they still apply:

* `forceLoginOrgUUID`
* `forceLoginMethod`
* `forceLoginGatewayUrl`
* `gatewayInternalNetworks`

### Compose every managed source

To have Claude Code apply every [admin source](#how-claude-code-combines-managed-sources) your organization delivers, set [`managedSourcesBehavior`](/docs/en/settings-reference#managedsourcesbehavior) to `"merge"` in the highest-ranked source you deploy. For a machine that doesn't receive server-managed settings, set the key in its MDM profile too. Requires Claude Code v2.1.242 or later.

> [!WARNING]
>
> Under `"merge"`, Claude Code adds a lower source's list entries, such as `permissions.allow` rules and hooks, to the policy. Turn it on only when developers can't create or edit an MDM policy or managed settings file on their machines.

The [`managedSourcesBehavior` entry](/docs/en/settings-reference#managedsourcesbehavior) shows how each kind of key combines. To confirm which sources combined on a machine, [read the `Setting sources` line in `/status`](#read-the-source-in-/status).

### Compute the policy with a helper program

A [`policyHelper`](/docs/en/settings-reference#policyhelper) is an executable your MDM policy or managed settings file names, and Claude Code runs it to compute managed settings at startup. When the selected source configures one and the helper emits a `managedSettings` object, that output changes what Claude Code reads:

* **The emitted `managedSettings` object is the only managed settings for the session**, including for [keys otherwise read from every admin source](#keys-read-from-every-admin-source), apart from [a few keys](/docs/en/settings-reference#write-the-helper-output)

For which helper runs fail, and what Claude Code does when one does, see [Helper failures](/docs/en/settings-reference#helper-failures).

### Let an embedding host add policy

When another application launches Claude Code, such as Claude Desktop, an IDE extension, or an Agent SDK app, that host can pass its own managed settings through the SDK `managedSettings` option. Claude Code calls these parent settings.

By default, Claude Code can ignore parent settings when an [admin source](#how-claude-code-combines-managed-sources) supplies the policy. To merge them with that policy, set [`parentSettingsBehavior`](/docs/en/settings-reference#parentsettingsbehavior) to `"merge"` in the highest-priority managed source. In a Claude Desktop Code tab session where [a gateway's `code` settings apply](/docs/en/claude-apps-gateway-config#apply-code-settings-in-the-code-tab), Claude Code merges them by default.

> [!WARNING]
>
> Claude Code [filters parent settings](/docs/en/claude-apps-gateway#restrict-parent-settings), but some keys that pass the filter can grant access. Unless you also set the [`allowManaged*Only` locks](/docs/en/claude-apps-gateway#deploy-the-locks), the host's permission allow rules and sandbox allowlists apply. For keys such as `availableModels`, see [Settings the locks don't cover](/docs/en/claude-apps-gateway#settings-the-locks-dont-cover).

A [`policyHelper`](/docs/en/settings-reference#policyhelper) can turn parent merging off. Its entry says when.

#### Keep Cowork folder access when only managed rules apply

[Cowork](https://claude.com/docs/cowork/overview) sessions in the Claude Desktop app run on Claude Code with allow rules that Cowork supplies for their working folders, such as the folder the user connects.

If you set [`allowManagedPermissionRulesOnly`](/docs/en/settings-reference#allowmanagedpermissionrulesonly), file edits in those folders lose their pre-approval. In a Cowork session that asks before edits, Cowork can't show the permission prompt. Claude then reports each write as blocked and gives a protected location or a path outside the connected folder as the reason.

To restore the writes, add allow rules for those folders to the managed source Claude Code [selects](#precedence-within-the-managed-tier) on those machines: on an MDM-managed fleet, that's the MDM policy rather than a separate managed settings file. This example uses the file form, and an MDM policy takes the same keys. It keeps `allowManagedPermissionRulesOnly` set and allows edits under a `CoworkProjects` folder in each user's home directory; replace the path with the folders your users connect:

```json managed-settings.json theme={null}
{
  "allowManagedPermissionRulesOnly": true,
  "permissions": {
    "allow": [
      "Edit(~/CoworkProjects/**)"
    ]
  }
}
```

After you deploy the policy, Claude can save files under that folder in a new Cowork session. [Read and Edit rules](/docs/en/permissions#read-and-edit) cover the path syntax, including the `//` form for absolute paths.

### What a developer can change

Some managed keys set a default that a developer can change with a flag, a command, or an environment variable.

The following table shows five of those keys, how a developer changes each one, and the key you deploy to limit the choice:

| Managed key | How a developer changes it | Key that limits the choice |
| :- | :- | :- |
| [`model`](/docs/en/settings-reference#model) | `--model`, `ANTHROPIC_MODEL`, `/model` | [`deniedModels`](/docs/en/settings-reference#deniedmodels), or [`availableModels`](/docs/en/settings-reference#availablemodels) plus [`enforceAvailableModels`](/docs/en/settings-reference#enforceavailablemodels) to cover the model picker's Default option |
| [`fallbackModel`](/docs/en/settings-reference#fallbackmodel) | `--fallback-model` | `deniedModels` or `availableModels` |
| [`permissions.defaultMode`](/docs/en/settings-reference#permissions-defaultmode) | `--permission-mode`, `--dangerously-skip-permissions`, `Shift+Tab` during a session | A [key that blocks one mode](/docs/en/permissions#permission-modes), such as [`permissions.disableBypassPermissionsMode`](/docs/en/settings-reference#permissions-disablebypasspermissionsmode) |
| [`effortLevel`](/docs/en/settings-reference#effortlevel) | `--effort`, `/effort`, `CLAUDE_CODE_EFFORT_LEVEL` | [`maxEffortLevel`](/docs/en/settings-reference#maxeffortlevel), which caps the level |
| [`autoCompactWindow`](/docs/en/settings-reference#autocompactwindow) | [`--autocompact`](/docs/en/model-config#set-the-auto-compact-window), `CLAUDE_CODE_AUTO_COMPACT_WINDOW` | A managed [`env`](/docs/en/settings-reference#env) value for that variable, which also overrides the flag. For Desktop and self-hosted runner sessions, see [which value takes precedence](/docs/en/settings-reference#how-env-values-interact-with-your-shell) |

For other keys, see the **Per-session overrides** lines in the [settings reference](/docs/en/settings-reference#all-settings).

Managed settings also have these limits:

* **Local admin rights**: a developer who is an administrator on the machine can edit the managed source itself, which is why MDM tooling can redeploy the profile or file on a schedule and why the HKLM registry and the macOS managed preferences domain exist.
* **The server-managed cache**: a developer's edit to the local cache [can apply at startup](/docs/en/server-managed-settings#security-considerations).
* **A repository's API key**: a developer who runs Claude Code with a Console organization's API key from a repository's settings [can lose server-managed settings](/docs/en/server-managed-settings#security-considerations).
* **Other tools**: managed settings bind Claude Code only. A developer who calls the API from another tool isn't under them.
* **Allow rules and allowlists**: a developer can [add entries](/docs/en/settings#lists-merge-instead-of-overriding) to lists such as `permissions.allow` and `allowedMcpServers`, so deploy the list's [`allowManaged*Only` key](#managed-only-settings) where it has one. With [`allowManagedPermissionRulesOnly`](/docs/en/settings-reference#allowmanagedpermissionrulesonly), move the deny and ask rules you rely on into managed settings too.
* **Allow rules that widen the sandbox**: if you set `allowManagedPermissionRulesOnly`, a developer can still add these allow rules:
  * **`WebFetch(domain:...)` rules**: to stop them, set [`allowManagedDomainsOnly`](/docs/en/settings-reference#sandbox-network-allowmanageddomainsonly) to `true`
  * **`Edit` rules**: you can't lock out the ones in a developer's user settings or `--settings` file

## Check that a policy is in force

A developer reports that a policy isn't applying, or you want to confirm a rollout landed before pushing it to the fleet. Two commands on that machine answer it: `/status` shows which managed source Claude Code selected, and `claude doctor` lists what it dropped.

### Read the source in /status

To see which managed source Claude Code selected, run `/status` inside the [Claude Code CLI](/docs/en/quickstart) in a terminal on the developer's machine and read the `Setting sources` line. In the [Claude Desktop](/docs/en/desktop) Code tab, the command opens a card that doesn't show this line.

When a managed source is in effect, the line lists `Enterprise managed settings` with the source that Claude Code selected in parentheses:

* `(remote)`: server-managed settings from claude.ai or a gateway
* `(plist)` or `(HKLM)`: an MDM or OS policy
* `(file)`, `(drop-ins)`, or `(file + drop-ins)`: `managed-settings.json`, the drop-in directory, or both
* `(remote + file, merged)`, or another list ending in `, merged`: your organization [composes every managed source](#compose-every-managed-source), and Claude Code merged the listed sources into the policy. A lower source can still supply `env` variables without appearing in the list. Requires Claude Code v2.1.242 or later
* `(HKCU)`: the user-writable registry fallback
* `(parent process)`: an [embedding host](#let-an-embedding-host-add-policy) supplied the settings
* `(helper)`: a [`policyHelper`](/docs/en/settings-reference#policyhelper) configured by the selected MDM or file source

These `/status` lines name a managed source that reached the machine and that Claude Code didn't select:

* `Skipped sources`: Claude Code selected another source. [How Claude Code combines managed sources](#how-claude-code-combines-managed-sources) gives the order. Requires Claude Code v2.1.242 or later.
* `Partly applied sources`: the developer is signed in to an Enterprise Admin Console organization, and some of the source's settings [apply alongside the organization's](https://claude.com/docs/third-party/claude-desktop/admin-console-claude-code#which-settings-take-priority). Requires Claude Code v2.1.336 or later

On v2.1.242 or later, if no `/status` line names a source you deployed, check that source:

* **Managed settings file or MDM policy**: confirm that it sits at [the location for the OS](#where-each-mechanism-stores-the-policy) and contains a [policy key](#how-claude-code-combines-managed-sources)
* **Server-managed settings**: on v2.1.248 or later, run `claude doctor` in a shell on the developer's machine to see the [fetch outcome](/docs/en/server-managed-settings#verify-settings-delivery)

### Find entries Claude Code dropped

If your managed settings file, MDM profile, registry value, or server-managed payload fails schema validation, Claude Code first skips each individual entry it can repair, such as one invalid permission rule, and warns about each one. Claude Code then drops any value that still fails, unless the value belongs to one of the keys that [fail closed](#keys-that-fail-closed) instead.

Claude Code is stricter with the `managedSettings` a [`policyHelper`](/docs/en/settings-reference#policyhelper) emits: it makes the same entry repairs, but any schema violation that survives fails the whole helper run, and at startup Claude Code refuses to start, the same as for a helper that exits non-zero.

When a managed settings file, drop-in file, MDM plist, or HKLM registry value is present but can't be parsed as a JSON object, Claude Code refuses to start and prints [an error naming the source](/docs/en/errors#managed-settings-document-could-not-be-parsed), even when another admin source delivers a valid policy. Each source fails this way when:

* **Managed settings file or drop-in file**: the file isn't valid JSON, or its top level isn't an object
* **MDM plist**: macOS's `plutil` reports the plist malformed, or its converted content isn't a JSON object
* **HKLM registry value**: the `Settings` value isn't a string, is empty, or doesn't hold a JSON object

Three source states don't cause this refusal:

* An absent file, profile, or registry value isn't a failure; Claude Code runs without that source.
* An empty managed settings file counts as `{}`.
* A malformed value in the user-writable HKCU registry key never blocks launch. Claude Code reports it as a notice in `/status` and `claude doctor` instead.

If a managed settings file, drop-in file, `managed-settings.d/` directory, or MDM profile exists but can't be read and no admin source supplies a policy, sessions exit unless access was denied:

* If the operating system denied the read, for example on a root-only file, every session starts without that source's policies. `/status` and `claude doctor` record the failure, and a run with `-p` also prints it to stderr.
* For any other read failure, such as an I/O error, every session exits at startup with [a message to contact an administrator](/docs/en/errors#unable-to-read-managed-policy-settings).

To find a dropped entry, look in one of three places:

* Interactive sessions show a dialog at startup listing the invalid entries.
* Non-interactive runs with `-p` print a summary to stderr.
* [`claude doctor`](/docs/en/debug-your-config) lists each invalid entry with its source and field.

#### Keys that fail closed

When a managed source sets a top-level key that has a single restrictive value, such as `allowManagedPermissionRulesOnly`, `disableAutoMode`, or `skipDangerousModePermissionPrompt`, to something Claude Code can't read, the key reads as that value until you fix it. The report says the key `was present but invalid` and names the value Claude Code treats it as. For a key inside `sandbox`, see [Invalid values inside `sandbox`](#invalid-values-inside-sandbox).

These cases don't fail closed:

* A `null` removes the key.
* In settings you deploy, an invalid `disableAllHooks`, even a quoted Boolean, is dropped with a warning, because enforcing `true` would also unload your managed hooks. An invalid value from an [embedding host](#let-an-embedding-host-add-policy) can still turn off user, project, and local hooks.
* For every other Boolean key the rule covers, the string `"true"` or `"false"` reads as that Boolean, with a notice in `/status` asking you to drop the quotes.

Claude Code repairs the `permissions`, `autoMode`, `worktree`, and `attribution` blocks per field instead of dropping them whole:

* A lock inside one, such as `permissions.disableBypassPermissionsMode`, reads as its restrictive value.
* An invalid `permissions.defaultMode` reads as `default`.
* While a `deny` or `ask` list in `permissions` can't be read at all, Claude Code withholds `allow` and `additionalDirectories`, so the grants never apply without the restrictions written beside them. The report names each withheld grant and the list that couldn't be read.
* In `autoMode`, a `soft_deny` or `hard_deny` list that can't be read, or that lost an invalid entry, withholds `allow` and `environment` the same way.

The fail-closed rule for keys with a single restrictive value and the per-field repairs require Claude Code v2.1.282 or later.

These keys have their own fallback:

| Field | Behavior when present but invalid |
| :- | :- |
| `allowedMcpServers` | Enforced as an empty allowlist until the value is fixed, so no MCP servers that users add are admitted. Servers your organization delivers through [`managedMcpServers`](/docs/en/settings-reference#managedmcpservers) still load, and `managed-mcp.json` servers load per [Servers that skip the allowlist check](/docs/en/managed-mcp#servers-that-skip-the-allowlist-check). An individual invalid entry is stripped and the valid subset is enforced. |
| [`allowedProviders`](/docs/en/settings-reference#allowedproviders) | Enforced as an empty allowlist until the value is fixed, so every API provider is refused and Claude Code doesn't start on the machine. If only an individual entry isn't a known provider name, Claude Code drops and reports that entry and enforces the rest. |
| `allowedHttpHookUrls` | Claude Code enforces an empty managed [allowlist](/docs/en/settings-reference#allowedhttphookurls) until you fix the value, so an HTTP hook runs only if another settings file lists its URL. If only an individual entry is invalid, Claude Code strips that entry and enforces the rest. |
| `httpHookAllowedEnvVars` | Claude Code enforces an empty managed [allowlist](/docs/en/settings-reference#httphookallowedenvvars) until you fix the value, so a header variable is interpolated only if another settings file names it. If only an individual entry is invalid, Claude Code strips that entry and enforces the rest. |
| `allowedChannelPlugins` | Claude Code enforces an empty allowlist until you fix the value, so no channel plugin passed to `--channels` is admitted. If only an individual entry is invalid, it strips that entry and enforces the rest. |
| `strictKnownMarketplaces` | Enforced as an empty allowlist until the value is fixed, so no [marketplace source](/docs/en/plugins/org#restrict-what-users-can-install) is admitted. An individual entry that is invalid or can't be enforced, such as a `hostPattern` regex that doesn't compile, is stripped and the valid subset is enforced. |
| `availableModels` | Enforced as an empty allowlist until fixed, so only the Default model is available; a non-string entry is stripped and the valid subset enforced. |
| [`availableModelsMatch`](/docs/en/settings-reference#availablemodelsmatch) | Treated as `exact` until the value is fixed. |
| [`allowedAdminConsoleOrgUUIDs`](/docs/en/settings-reference#allowedadminconsoleorguuids) | Treated as an empty list until the value is fixed. |
| `forceLoginOrgUUID` | No organization is permitted to log in until the value is fixed. |
| `gatewayInternalNetworks` | When the invalid value comes from the highest managed source on the machine, `/login` refuses new [cloud gateway](/docs/en/claude-apps-gateway#allow-a-gateway-on-public-address-space-you-own) sign-ins on that machine until the value is fixed. |
| `crossSessionInbound` | Treated as `refuse`, the most restrictive value, so inbound [cross-session messages](/docs/en/cross-session-messaging#control-inbound-messages) are refused until the value is fixed. The developer sees [a warning](/docs/en/errors#crosssessioninbound-must-be-one-of-accept-hold-refuse). |
| `deniedMcpServers` | An individual invalid entry is stripped and the valid subset is enforced. A wholly invalid value is dropped with a warning, since denying every server would block servers the policy never named. |
| [`deniedModels`](/docs/en/settings-reference#deniedmodels) | A non-string entry is stripped and the rest of the list is enforced. A wholly invalid value is dropped with a warning and blocks no models until it is fixed. |
| `blockedMarketplaces` | An individual invalid entry is stripped and the valid subset is enforced. An entry that parses but can never match, such as a `hostPattern` regex that doesn't compile, is kept with a warning. It blocks nothing until fixed, but [marketplace restrictions](/docs/en/plugins/org#restrict-what-users-can-install) stay active. A wholly invalid value is dropped with a warning, since blocking every marketplace would block sources the policy never named. |
| `sandbox` | When one value inside the block is invalid, Claude Code doesn't drop the whole block. For what happens to each kind of invalid field, see [Invalid values inside `sandbox`](#invalid-values-inside-sandbox). |
| `sandbox.credentials` | A recoverable invalid entry is degraded to `mode: "deny"` with a warning; an unrecoverable one is stripped; valid entries stay enforced. See [invalid credential entries](/docs/en/settings-reference#invalid-credential-entries-in-managed-settings). |
| `strictPluginOnlyCustomization` | Treated as `true`, locking all four surfaces, when the value is neither a boolean nor an array. An array entry that this version doesn't recognize as a surface locks nothing; a status note counts such entries so you can check them for typos. |
| `enabledPlugins` | An invalid entry is dropped with a warning and the other entries stay enforced. A value that isn't a map of plugin IDs, or whose every entry is invalid, is dropped whole with a warning. |

`allowedHttpHookUrls` and `httpHookAllowedEnvVars` merge across settings files, so entries in your user, project, or local settings still apply while the managed list is empty.

The fallbacks for those two keys and for `allowedChannelPlugins` require Claude Code v2.1.267 or later; earlier versions drop the whole key when its value or any entry is invalid. The `strictKnownMarketplaces` and `blockedMarketplaces` fallbacks require Claude Code v2.1.277 or later; earlier versions drop the whole key when its value or any entry is invalid. The `strictPluginOnlyCustomization` and `enabledPlugins` fallbacks require Claude Code v2.1.282 or later.

`requiredMinimumVersion` and `requiredMaximumVersion` fail open by design: an invalid value is dropped rather than enforced.

#### Invalid values inside `sandbox`

When one value in your managed `sandbox` block is invalid, Claude Code doesn't drop the whole block, because it validates each field on its own. This per-field handling requires Claude Code v2.1.283 or later. On versions before v2.1.283, Claude Code drops every `sandbox` field except [`credentials`](/docs/en/settings-reference#invalid-credential-entries-in-managed-settings) when a value outside `credentials` is invalid.

The warning you get for an invalid field names the field and tells you what happens to it. What happens depends on what the field controls:

* If you set a Boolean key to a quoted `"true"` or `"false"`, the value counts as that Boolean. Instead of a warning, `/status` shows a notice asking you to remove the quotes.
* If `failIfUnavailable` is invalid, Claude Code drops the value rather than treating it as `true`, so an unreadable value never stops sessions from starting across your fleet.
* Claude Code treats every other invalid Boolean as the value that keeps the sandbox strictest until you fix it. A key that turns the sandbox or one of its restrictions on, such as `enabled` or `network.allowManagedDomainsOnly`, counts as `true`. A key that loosens it, such as `allowUnsandboxedCommands`, counts as `false`.
* In a list outside `credentials`, such as `excludedCommands` or `network.allowedDomains`, Claude Code drops an invalid entry and keeps the rest of the list. A list that isn't an array, or that has no valid entry, doesn't apply at all.
* While `network.deniedDomains` or any entry in it is invalid, Claude Code also withholds `network.allowedDomains`, so the managed allowlist grants nothing until you fix the deny list.
* While `filesystem.denyRead`, `filesystem.denyWrite`, or any entry in either is invalid, Claude Code also withholds both `filesystem.allowRead` and `filesystem.allowWrite` until you fix the deny list.

## Keys only a managed source can set

Claude Code reads the following keys only from a managed source; placing them in user or project settings files has no effect.

Some managed-only keys lock another key. For example, any level can set `sandbox.network.allowedDomains`, and `sandbox.network.allowManagedDomainsOnly` makes the sandbox honor only the managed value.

The table covers the permission, plugin, and delivery controls. For any key not listed here, the Scope column of the [settings reference](/docs/en/settings-reference#all-settings) index says whether it's managed-only.

| Setting | Description |
| :- | :- |
| [`allowAllClaudeAiMcps`](/docs/en/settings-reference#allowallclaudeaimcps) | Load the claude.ai connectors Claude Code fetches itself alongside a deployed `managed-mcp.json` instead of suppressing them |
| [`allowedChannelPlugins`](/docs/en/settings-reference#allowedchannelplugins) | Allowlist of channel plugins that may push messages. Replaces the default Anthropic allowlist when set. Requires `channelsEnabled: true`. See [Restrict which channel plugins can run](/docs/en/channels#restrict-which-channel-plugins-can-run) |
| [`allowManagedHooksOnly`](/docs/en/settings-reference#allowmanagedhooksonly) | When `true`, restricts which hooks run; see [what runs under `allowManagedHooksOnly`](/docs/en/settings-reference#what-runs-under-allowmanagedhooksonly) for the full effect list |
| [`allowManagedMcpServersOnly`](/docs/en/settings-reference#allowmanagedmcpserversonly) | When `true`, only `allowedMcpServers` from managed settings are respected. See [Keys read from every admin source](#keys-read-from-every-admin-source) for which managed sources can set it, and [Managed MCP configuration](/docs/en/managed-mcp) |
| [`allowManagedPermissionRulesOnly`](/docs/en/settings-reference#allowmanagedpermissionrulesonly) | Limits which permission rules from developers' settings apply |
| [`blockedMarketplaces`](/docs/en/settings-reference#blockedmarketplaces) | Blocklist of marketplace sources. See [managed marketplace restrictions](/docs/en/plugins/org#restrict-what-users-can-install) |
| [`channelsEnabled`](/docs/en/settings-reference#channelsenabled) | Allow [channels](/docs/en/channels) for the organization. See [enterprise controls](/docs/en/channels#enterprise-controls) for the default on each plan |
| [`disableCommandPluginSources`](/docs/en/settings-reference#disablecommandpluginsources) | When `true`, blocks [`command` plugin sources](/docs/en/plugins/marketplace-reference#command-plugin-source). Also blocks marketplace [`headersHelper` commands](/docs/en/plugins/host-marketplace#authenticate-archive-downloads), except for a marketplace that managed settings themselves declare. When unset, follows `allowManagedHooksOnly`. Requires Claude Code v2.1.229 or later, and the `headersHelper` block requires v2.1.238 or later |
| [`disableDirectMcpSkills`](/docs/en/settings-reference#disabledirectmcpskills) | Controls [skills from MCP servers other than claude.ai connectors](/docs/en/mcp#turn-on-skills-for-an-organization). Set to `false` to turn them on for Team and Enterprise plans or a [cloud provider](/docs/en/mcp#mcp-skills-on-cloud-providers), or to `true` to turn them off. Skills from MCP servers require Claude Code v2.1.331 or later, or v2.1.347 or later on a cloud provider |
| [`disableSideloadFlags`](/docs/en/settings-reference#disablesideloadflags) | Reject the `--plugin-dir`, `--plugin-url`, `--agents`, and `--mcp-config` flags at startup. In cloud sessions, Claude Code instead starts the session and ignores the server-delivered `--mcp-config` servers, with exceptions such as those the [`disableSideloadFlags` entry](/docs/en/settings-reference#disablesideloadflags) lists. Requires Claude Code v2.1.193 or later |
| [`forceRemoteSettingsRefresh`](/docs/en/settings-reference#forceremotesettingsrefresh) | When `true`, a session that fetches server-managed settings waits for a fresh fetch at startup and exits if the fetch fails. See [fail-closed enforcement](/docs/en/server-managed-settings#enforce-fail-closed-startup) |
| [`managedMcpServers`](/docs/en/settings-reference#managedmcpservers) | Remote MCP servers provided to every user alongside their own. It provides servers rather than locking anything down. See [Provide servers through managed settings](/docs/en/managed-mcp#provide-servers-through-managed-settings). Requires Claude Code v2.1.259 or later |
| [`managedSourcesBehavior`](/docs/en/settings-reference#managedsourcesbehavior) | Whether Claude Code applies one managed source or [composes every one of them](#compose-every-managed-source) |
| [`parentSettingsBehavior`](/docs/en/settings-reference#parentsettingsbehavior) | Whether host-supplied parent settings merge under the managed policy |
| [`pluginSuggestionMarketplaces`](/docs/en/settings-reference#pluginsuggestionmarketplaces) | Marketplaces whose plugins Claude Code may suggest to users in the terminal |
| [`pluginTrustMessage`](/docs/en/settings-reference#plugintrustmessage) | Custom message appended to the plugin trust warning |
| [`policyHelper`](/docs/en/settings-reference#policyhelper) | Executable that computes managed settings at startup; see [Compute managed settings with a policy helper](/docs/en/settings-reference#policyhelper) |
| [`sandbox.filesystem.allowManagedReadPathsOnly`](/docs/en/settings-reference#sandbox-filesystem-allowmanagedreadpathsonly) | When `true`, only `filesystem.allowRead` paths from managed settings are respected. `denyRead` still merges from all sources |
| [`sandbox.network.allowManagedDomainsOnly`](/docs/en/settings-reference#sandbox-network-allowmanageddomainsonly) | Honor only managed allow entries, such as `allowedDomains` and `WebFetch(domain:...)` allow rules, in the sandbox's network allowlist; block other domains for sandboxed commands automatically |
| [`strictKnownMarketplaces`](/docs/en/settings-reference#strictknownmarketplaces) | Controls which plugin marketplace sources users can add and install plugins from. See [managed marketplace restrictions](/docs/en/plugins/org#restrict-what-users-can-install) |
| [`strictPluginOnlyCustomization`](/docs/en/settings-reference#strictpluginonlycustomization) | Block skills, agents, hooks, and MCP servers from user and project sources; `true` locks all four, an array names which |
| [`wslInheritsWindowsSettings`](/docs/en/settings-reference#wslinheritswindowssettings) | When set in the HKLM registry or a file under `C:\Program Files\ClaudeCode`, have Claude Code on WSL read the managed settings you deploy on Windows |

> [!NOTE]
>
> On Team and Enterprise plans, an Owner enables or disables [Remote Control](/docs/en/remote-control) and [cloud sessions](/docs/en/claude-code-on-the-web) organization-wide in [Claude Code admin settings](https://claude.ai/admin-settings/claude-code). When an Owner turns Remote Control off, already-connected sessions that run Claude Code v2.1.286 or later disconnect too. Each one disconnects the next time it refreshes your organization's policy, about once an hour. For what happens in those sessions, see [`Remote Control was turned off by your organization's policy`](/docs/en/remote-control#remote-control-was-turned-off-by-your-organizations-policy).
>
> Remote Control can additionally be disabled per device with the [`disableRemoteControl`](/docs/en/settings-reference#disableremotecontrol) setting. Cloud sessions have no per-device managed settings key.

To check whether your organization's Remote Control setting reached a given machine, run `claude doctor` there. The `Organization policy` line says where Claude Code loaded the policy from or why it didn't load. Requires Claude Code v2.1.261 or later. In a running session, `/status` shows the same line when the policy didn't load.

## Turn telemetry off for your organization

Claude Code sends Anthropic operational [telemetry](/docs/en/data-usage#telemetry-services) by default on sessions that use the Anthropic API, whether directly, through an LLM gateway, or through a custom `ANTHROPIC_BASE_URL`; [Default behaviors by API provider](/docs/en/data-usage#default-behaviors-by-api-provider) says which providers send it. To turn it off for every developer without relying on each person's shell, deliver `DISABLE_TELEMETRY` through the `env` block of your managed settings. This example sets `DISABLE_TELEMETRY` for everyone the policy reaches:

```json theme={null}
{
  "env": {
    "DISABLE_TELEMETRY": "1"
  }
}
```

Claude Code applies a value of `1` without showing the user the [approval dialog](/docs/en/server-managed-settings#environment-variables-and-the-approval-dialog).

If you turn telemetry off, Claude Code stops sending the usage data that feeds your organization's [analytics dashboard](/docs/en/analytics) for the developers the policy reaches. The variable also turns off [feature-flag fetching](/docs/en/env-vars#features-that-need-feature-flag-fetching) for those developers. For Remote Control, see the [Remote Control requirements](/docs/en/remote-control#requirements).

> [!WARNING]
>
> If you set `DISABLE_TELEMETRY` only in server-managed settings, [sessions that skip them](/docs/en/server-managed-settings#platform-availability) can keep sending telemetry, such as when developers set a custom `ANTHROPIC_BASE_URL` in their shell or user settings. To turn telemetry off on developers' machines, also deliver `DISABLE_TELEMETRY` through [MDM or a managed settings file](#choose-a-delivery-mechanism).

[Where and when a policy applies](#where-and-when-a-policy-applies) says which delivery mechanism reaches each surface, and [Platform availability](/docs/en/server-managed-settings#platform-availability) says which sessions skip the server-managed settings fetch.

If your organization uses customer-managed encryption keys and routes Claude Code through a gateway, [Configure proxies and gateways](/docs/en/third-party-integrations#configure-proxies-and-gateways) says why those sessions need this variable.

## See also

* [Set up Claude Code for your organization](/docs/en/admin-setup): decide what to enforce and how
* [Server-managed settings](/docs/en/server-managed-settings): deliver policy from the claude.ai console or a gateway
* [Managed MCP configuration](/docs/en/managed-mcp): control which MCP servers developers can use
* [All settings](/docs/en/settings-reference): every key, with whether a managed source can set it
* [Example settings files](/docs/en/settings-example#an-organizations-managed-settings): a complete `managed-settings.json` showing the shape of the managed keys