# Claude Code on Microsoft Foundry
Source: https://code.claude.com/docs/en/microsoft-foundry

Learn about configuring Claude Code through Microsoft Foundry, including setup, configuration, and troubleshooting.

**Deploying Claude Code across your organization?** Talk to sales about enterprise plans, SSO, and centralized billing.

View plans
Contact sales

This page covers setting up Microsoft Foundry for the Claude Code CLI.

> [!NOTE]
>
> To use Microsoft Foundry in the **Code** tab of the Claude Desktop app, you or your administrator configures the app:
>
> * **Your organization installed the app**: ask your administrator to [configure it for Microsoft Foundry](https://claude.com/docs/third-party/claude-desktop/foundry)
> * **You install the app yourself**: follow the [single-machine setup steps](https://claude.com/docs/third-party/claude-desktop/installation#single-machine-setup) and enter the [connection and model values for Microsoft Foundry](https://claude.com/docs/third-party/claude-desktop/foundry#configure-the-app)

## Prerequisites

Before configuring Claude Code with Microsoft Foundry, ensure you have:

* An Azure subscription with access to Microsoft Foundry
* RBAC permissions to create Microsoft Foundry resources and deployments
* Azure CLI installed and configured (optional - only needed if you don't have another mechanism for getting credentials)

> [!NOTE]
>
> If you are deploying Claude Code to multiple users, [pin your model versions](#4-pin-model-versions) before rolling out.

## Setup

### 1. Provision Microsoft Foundry resource

First, create a Claude resource in Azure:

1. Go to the [Microsoft Foundry portal](https://ai.azure.com/)
2. [Create a new resource](https://platform.claude.com/docs/en/build-with-claude/claude-in-microsoft-foundry#provisioning-foundry-resources), noting your resource name
3. [Create deployments](https://platform.claude.com/docs/en/build-with-claude/claude-in-microsoft-foundry#creating-foundry-deployments) for the Claude models, noting the deployment name you give each; you'll set these names as the model variables in step 4:

   * Claude Opus
   * Claude Sonnet
   * Claude Haiku

   When you configure a deployment, you also choose its [hosting option](https://platform.claude.com/docs/en/build-with-claude/claude-in-microsoft-foundry#hosting-options), which determines whether inference runs on Azure or on Anthropic infrastructure.

### 2. Configure Azure credentials

Claude Code supports three authentication methods for Microsoft Foundry. Choose the method that best fits your security requirements:

* [API key](#use-an-api-key): you copy a key from the Microsoft Foundry portal and set it as `ANTHROPIC_FOUNDRY_API_KEY`
* [Microsoft Entra ID](#use-microsoft-entra-id): Claude Code gets tokens through the Azure SDK default credential chain, for example from an `az login` session, so there's no API key to store
* [Bearer token](#use-a-bearer-token): another process obtains a Microsoft Entra ID access token and you pass it in `ANTHROPIC_FOUNDRY_AUTH_TOKEN`

> [!NOTE]
>
> When using Microsoft Foundry, the `/logout` command is unavailable since authentication is handled through Azure credentials.

#### Use an API key

Copy a key from the Microsoft Foundry portal, then set it as an environment variable:

1. Go to your resource in the Microsoft Foundry portal
2. Open the **Endpoints and keys** section
3. Copy **API Key**
4. Set the environment variable, replacing `your-azure-api-key` with the key you copied:

> [tab] Bash or Zsh
>
> ```bash theme={null}
> export ANTHROPIC_FOUNDRY_API_KEY=your-azure-api-key
> ```

> [tab] PowerShell
>
> ```powershell theme={null}
> $env:ANTHROPIC_FOUNDRY_API_KEY = "your-azure-api-key"
> ```

#### Use Microsoft Entra ID

Leave `ANTHROPIC_FOUNDRY_API_KEY` and `ANTHROPIC_FOUNDRY_AUTH_TOKEN` unset. Claude Code then uses the Azure SDK [default credential chain](https://learn.microsoft.com/en-us/azure/developer/javascript/sdk/authentication/credential-chains#defaultazurecredential-overview).
This supports a variety of methods for authenticating local and remote workloads.

On a local machine, sign in with the Azure CLI:

```bash theme={null}
az login
```

For the roles your identity needs, see [Azure RBAC configuration](#azure-rbac-configuration).

#### Use a bearer token

Claude Code sends the value of `ANTHROPIC_FOUNDRY_AUTH_TOKEN` on every request as the `Authorization: Bearer` header. Use this option when another process, such as a host application or a sign-in script, has already obtained an access token for you.

Set the variable to a bearer token that Microsoft Entra ID issued for your resource:

> [tab] Bash or Zsh
>
> ```bash theme={null}
> export ANTHROPIC_FOUNDRY_AUTH_TOKEN=your-entra-access-token
> ```

> [tab] PowerShell
>
> ```powershell theme={null}
> $env:ANTHROPIC_FOUNDRY_AUTH_TOKEN = "your-entra-access-token"
> ```

`ANTHROPIC_FOUNDRY_AUTH_TOKEN` takes precedence over `ANTHROPIC_FOUNDRY_API_KEY` and over the default credential chain.

### 3. Configure Claude Code

Set the following environment variables to enable Microsoft Foundry:

> [tab] Bash or Zsh
>
> ```bash theme={null}
> # Enable Microsoft Foundry integration
> export CLAUDE_CODE_USE_FOUNDRY=1
>
> # Azure resource name (replace {resource} with your resource name)
> export ANTHROPIC_FOUNDRY_RESOURCE={resource}
> # Or provide the full base URL:
> # export ANTHROPIC_FOUNDRY_BASE_URL=https://{resource}.services.ai.azure.com/anthropic
> ```

> [tab] PowerShell
>
> ```powershell theme={null}
> # Enable Microsoft Foundry integration
> $env:CLAUDE_CODE_USE_FOUNDRY = "1"
>
> # Azure resource name (replace {resource} with your resource name)
> $env:ANTHROPIC_FOUNDRY_RESOURCE = "{resource}"
> # Or provide the full base URL:
> # $env:ANTHROPIC_FOUNDRY_BASE_URL = "https://{resource}.services.ai.azure.com/anthropic"
> ```

Set `ANTHROPIC_FOUNDRY_RESOURCE` to the resource name alone, such as `my-resource`. Claude Code [refuses a URL or host name](/docs/en/errors#anthropic-foundry-resource-must-be-a-foundry-resource-name) when you send a message.

### 4. Pin model versions

> [!WARNING]
>
> Pin specific model versions for every deployment. Without pinning, model aliases such as `sonnet` and `opus` resolve to Claude Code's built-in default for Microsoft Foundry. That default can lag the newest release and may not yet be available in your account.
>
> When your resource has no deployment for the default, Claude Code switches to an older model or the request fails. A switch shows a message that starts with `Switched to <fallback> because <model> is not available`. When you create Azure deployments, select a specific model version rather than "auto-update to latest."

For each alias's default version on Microsoft Foundry, see [Model aliases](/docs/en/model-config#model-aliases).

For each model you [deployed](#1-provision-microsoft-foundry-resource), set the matching variable, such as `ANTHROPIC_DEFAULT_OPUS_MODEL` for an Opus model, to the deployment name.

This example uses deployments named after their model IDs:

> [tab] Bash or Zsh
>
> ```bash theme={null}
> export ANTHROPIC_DEFAULT_OPUS_MODEL='claude-opus-4-8'
> export ANTHROPIC_DEFAULT_SONNET_MODEL='claude-sonnet-5'
> export ANTHROPIC_DEFAULT_HAIKU_MODEL='claude-haiku-4-5'
> ```

> [tab] PowerShell
>
> ```powershell theme={null}
> $env:ANTHROPIC_DEFAULT_OPUS_MODEL = "claude-opus-4-8"
> $env:ANTHROPIC_DEFAULT_SONNET_MODEL = "claude-sonnet-5"
> $env:ANTHROPIC_DEFAULT_HAIKU_MODEL = "claude-haiku-4-5"
> ```

Background tasks such as session title generation use the small/fast model, normally a Haiku-class model. On Microsoft Foundry, Claude Code defaults this to the primary model because not every account has a Haiku deployment. To use Haiku for background tasks, set `ANTHROPIC_DEFAULT_HAIKU_MODEL` to a Haiku deployment that is available in your account, as shown above.

For current and legacy model IDs, see [Models overview](https://platform.claude.com/docs/en/about-claude/models/overview). See [Model configuration](/docs/en/model-config#pin-models-for-third-party-deployments) for the full list of environment variables.

[Prompt caching](/docs/en/prompt-caching) is enabled automatically. To request a 1-hour cache TTL instead of the 5-minute default, set the following variable; cache writes with a 1-hour TTL are billed at a higher rate:

> [tab] Bash or Zsh
>
> ```bash theme={null}
> export ENABLE_PROMPT_CACHING_1H=1
> ```

> [tab] PowerShell
>
> ```powershell theme={null}
> $env:ENABLE_PROMPT_CACHING_1H = "1"
> ```

To set different TTLs for your main conversation and for the requests Claude Code makes outside it, [choose the TTL yourself](/docs/en/prompt-caching#choose-the-ttl-yourself).

### 5. Run Claude Code

With the environment variables set, start Claude Code from your project directory:

```bash theme={null}
claude
```

Claude Code reads `CLAUDE_CODE_USE_FOUNDRY` and the other Microsoft Foundry variables from the environment and connects to your Azure resource on the first prompt. Unlike Amazon Bedrock and Google Cloud's Agent Platform, Microsoft Foundry has no interactive setup wizard.

To verify your setup, run `/status` inside Claude Code. The API provider line shows `Microsoft Foundry`, along with the resource name or base URL you configured.

## Azure RBAC configuration

If you authenticate with Microsoft Entra ID or a bearer token it issued, assign your identity the `Foundry User` or `Cognitive Services User` role on your Foundry resource. You might still see `Foundry User` under its previous name, `Azure AI User`.

If these roles don't meet your needs, see [Microsoft Foundry RBAC documentation](https://learn.microsoft.com/en-us/azure/foundry/concepts/rbac-foundry) for custom roles.

## 1M token context window

On Microsoft Foundry, Fable models, Sonnet 5 and later, Haiku 5.5, and Opus 4.7 and later run with the [1M token context window](https://platform.claude.com/docs/en/build-with-claude/context-windows#context-window-sizes-by-model) by default. For these models, you can leave the `[1m]` suffix off a deployment name that Claude Code can match to its model.

> [!NOTE]
>
> Claude Code reads the model from the deployment name in your model variables. Name each deployment with its model ID, such as `claude-opus-4-8`, or map the model to your deployment name with [`modelOverrides`](/docs/en/model-config#override-model-ids-per-version).

This `settings.json` entry tells Claude Code that a deployment named `team-opus-prod` serves Opus 4.8:

```json theme={null}
{
  "modelOverrides": {
    "claude-opus-4-8": "team-opus-prod"
  }
}
```

To keep a 200K window instead, set [`CLAUDE_CODE_DISABLE_1M_CONTEXT=1`](/docs/en/model-config#turn-off-1m-context).

If Claude Code can't match a deployment name to a model, it assumes a 1M window by default, so [set the real window](/docs/en/model-config#correct-the-window-for-a-gateway-or-custom-model-id) if your deployed model accepts less. Before v2.1.323, Claude Code assumed 200K by default, so on those versions append `[1m]` to the name in your model variables if the model accepts 1M.

Opus 4.6 and Sonnet 4.6 reach the 1M window when you append `[1m]` to the deployment name in `ANTHROPIC_DEFAULT_OPUS_MODEL` or `ANTHROPIC_DEFAULT_SONNET_MODEL`, as [Pin models for third-party deployments](/docs/en/model-config#pin-models-for-third-party-deployments) describes. Before v2.1.287, the Fable models and Opus 4.7 and later also needed that suffix on Microsoft Foundry and ran with a 200K window by default without it.

## Troubleshooting

If you receive an error "Failed to get token from azureADTokenProvider: ChainedTokenCredential authentication failed":

* Configure Entra ID on the environment, or set `ANTHROPIC_FOUNDRY_API_KEY`.

If requests fail with repeated connection errors on the first prompt:

* Check that `ANTHROPIC_FOUNDRY_RESOURCE` is set to your actual resource name rather than a placeholder. Claude Code builds the endpoint URL from this value, so an incorrect name points at a host that doesn't exist.

These errors can mean the model name that Claude Code sent doesn't match a deployment in your Microsoft Foundry resource:

* `DeploymentNotFound`
* `There's an issue with the selected model`
* `The model <model> is not available on your foundry deployment`

To fix the mismatch, do one of the following:

* [Set](/docs/en/model-config#setting-your-model) or [pin](#4-pin-model-versions) your model to an existing deployment's name.
* [Create the missing deployment](#1-provision-microsoft-foundry-resource).

If the API rejects requests with `The requested model is not available from any serving location permitted for this request`:

* Switch to a deployment of an earlier model version [where you set the model](/docs/en/model-config#setting-your-model) or [pinned it](#4-pin-model-versions).

## Additional resources

* [Microsoft Foundry documentation](https://learn.microsoft.com/en-us/azure/ai-foundry/what-is-azure-ai-foundry)
* [Microsoft Foundry models](https://ai.azure.com/explore/models)
* [Microsoft Foundry pricing](https://azure.microsoft.com/en-us/pricing/details/ai-foundry/)