# Monitoring
Source: https://code.claude.com/docs/en/monitoring-usage

Learn how to enable and configure OpenTelemetry for Claude Code.

Track Claude Code usage, costs, and tool activity across your organization by exporting telemetry data through OpenTelemetry (OTel). Claude Code exports metrics as time series data via the standard metrics protocol, events via the logs/events protocol, and optionally [distributed traces via OpenTelemetry](#traces-beta).

> [!NOTE]
>
> For the Claude API or Managed Agents, see [OpenTelemetry for the Claude API](https://platform.claude.com/docs/en/manage-claude/opentelemetry).

## Quick start

Configure OpenTelemetry using environment variables:

```bash theme={null}
# 1. Enable telemetry
export CLAUDE_CODE_ENABLE_TELEMETRY=1

# 2. Choose exporters (both are optional - configure only what you need)
export OTEL_METRICS_EXPORTER=otlp       # Options: otlp, prometheus, console, none
export OTEL_LOGS_EXPORTER=otlp          # Options: otlp, console, none

# 3. Configure OTLP endpoint (for OTLP exporter)
export OTEL_EXPORTER_OTLP_PROTOCOL=grpc
export OTEL_EXPORTER_OTLP_ENDPOINT=http://localhost:4317

# 4. Set authentication (if required)
export OTEL_EXPORTER_OTLP_HEADERS="Authorization=Bearer your-token"

# 5. For debugging: reduce export intervals, and reset them for production use
export OTEL_METRIC_EXPORT_INTERVAL=10000  # 10 seconds (default: 60000ms)
export OTEL_LOGS_EXPORT_INTERVAL=5000     # 5 seconds (default: 5000ms)

# 6. Run Claude Code
claude
```

To verify a setup that exports metrics, check your backend for the `claude_code.session.count` metric, which Claude Code emits when a session starts. To verify a logs-only setup, submit a prompt and check for the `claude_code.user_prompt` event.

If nothing arrives, start Claude Code with `claude --debug-file <path>` and check the log it writes to that path. Claude Code reports failures from the exporters you configure as `[3P telemetry]` errors, where 3P means third-party. Lines prefixed `[Anthropic telemetry]` describe [Anthropic's separate operational telemetry](/docs/en/data-usage#telemetry-services) and don't indicate a problem with your setup.

For full configuration options, see the [OpenTelemetry specification](https://github.com/open-telemetry/opentelemetry-specification/blob/main/specification/protocol/exporter.md#configuration-options).

## Administrator configuration

> [!NOTE]
>
> If you set **OTLP endpoint** under **Telemetry & updates** in the [Enterprise Admin Console](https://claude.com/docs/third-party/claude-desktop/admin-console-claude-code), terminal sessions that export there don't follow your endpoint, protocol, or gRPC certificate variables. To send their data somewhere else, change that field in the console. If you set `OTEL_EXPORTER_OTLP_ENDPOINT`, even in managed settings, those sessions still export to the console's collector.
>
> Run `/status` to check a session on Claude Code v2.1.331 or later. Only terminal sessions that get their collector from the console show a **Telemetry** row, which lists that collector's host. If the row starts with `not sent to`, the session isn't exporting. See [which computers follow the console](https://claude.com/docs/third-party/claude-desktop/admin-console-claude-code#which-settings-take-priority), [what else it replaces](https://claude.com/docs/third-party/claude-desktop/admin-console-claude-code-reference#managed-settings-beside-the-console), and [which certificate variables to set](#mtls-authentication).

Administrators can configure OpenTelemetry settings for all users through the [managed settings file](/docs/en/managed-settings#delivery-mechanisms). See the [settings precedence](/docs/en/settings#settings-precedence) for more information about how settings are applied.

Example managed settings configuration:

```json theme={null}
{
  "env": {
    "CLAUDE_CODE_ENABLE_TELEMETRY": "1",
    "OTEL_METRICS_EXPORTER": "otlp",
    "OTEL_LOGS_EXPORTER": "otlp",
    "OTEL_EXPORTER_OTLP_PROTOCOL": "grpc",
    "OTEL_EXPORTER_OTLP_ENDPOINT": "https://collector.example.com:4317",
    "OTEL_EXPORTER_OTLP_HEADERS": "Authorization=Bearer example-token"
  }
}
```

In the Claude Desktop app, Code tab sessions read these managed settings from the sources that [reach each kind of Desktop session](/docs/en/desktop#managed-settings). The OpenTelemetry form for Cowork under **Monitoring** in the admin console's [Data and privacy settings](https://claude.ai/admin-settings/data-privacy-controls) applies to Cowork sessions only, so neither the terminal CLI nor the Code tab exports to a collector you set there.

Claude Code ignores the [OpenTelemetry exporter variables](/docs/en/settings-reference#variables-claude-code-ignores-in-env) in a repository's `.claude/settings.json` and `.claude/settings.local.json`, so a repository can't use them to turn telemetry on, choose where it goes, or capture content. Set them in managed settings, or have each developer set them in their shell or `~/.claude/settings.json`. A repository can still turn a signal off by setting its exporter selector, such as `OTEL_LOGS_EXPORTER`, to `none`, unless managed settings, a `--settings` file, or the environment you start Claude Code from sets that variable.

Claude Code doesn't pass `OTEL_*` environment variables to the subprocesses it spawns, including the Bash tool, hooks, MCP servers, and language servers. An OpenTelemetry-instrumented application that you run through the Bash tool doesn't inherit Claude Code's exporter endpoint or headers, so set those variables directly in the command if that application needs to export its own telemetry.

### How managed settings lock the OTLP destination

Skip this section for sessions that export to the [Enterprise Admin Console's collector](#administrator-configuration).

On v2.1.217 or later, when you set an `OTEL_EXPORTER_OTLP_*` variable in managed settings, Claude Code removes conflicting developer-set variables at startup and logs a warning in the debug log. What it removes depends on which variable you set:

* **Endpoints**: when you set `OTEL_EXPORTER_OTLP_ENDPOINT`, Claude Code removes every developer-set per-signal endpoint. Developers can't point one signal at a different collector, so you don't need to also set the per-signal endpoint variables in managed settings.
* **Protocols**: when you set `OTEL_EXPORTER_OTLP_PROTOCOL`, Claude Code removes every developer-set per-signal protocol.
* **Credentials**: when you set `OTEL_EXPORTER_OTLP_HEADERS`, `OTEL_EXPORTER_OTLP_CLIENT_KEY`, or `OTEL_EXPORTER_OTLP_CLIENT_CERTIFICATE`, Claude Code removes the developer-set per-signal versions of that variable. It also removes every developer-set endpoint variable, generic or per-signal, since those credentials would otherwise reach a collector the managed settings didn't choose.
* **Exporter selectors**: Claude Code keeps developer-set `OTEL_METRICS_EXPORTER`, `OTEL_LOGS_EXPORTER`, and beta `OTEL_TRACES_EXPORTER` values, so a developer can still disable a signal or switch it to the console exporter. To lock these selectors, set them in managed settings. If you use more than one [admin source](/docs/en/managed-settings#precedence-within-the-managed-tier), check [how the `env` block merges](/docs/en/server-managed-settings#per-key-exceptions-across-managed-sources).
* **Beta tracing endpoints**: with [detailed beta tracing](#traces-beta) active, Claude Code exports logs and traces to `BETA_TRACING_ENDPOINT` instead of through the logs and traces exporters. On v2.1.251 or later, it removes a developer-set `BETA_TRACING_ENDPOINT` when a managed setting such as one of these decides where logs or traces go:

  * A generic or logs/traces endpoint or credential
  * An [`otelHeadersHelper`](/docs/en/settings-reference#otelheadershelper)

  A metrics-only endpoint or credential doesn't remove it.

To route one signal to a different collector, set its per-signal variable in managed settings, as the [SIEM example](#send-events-to-a-siem) does. If you set a per-signal credential there, Claude Code removes the developer-set endpoint for that signal.

This removal behavior changes where telemetry is delivered, not what Claude Code collects.

#### Desktop app and self-hosted runner sessions

The desktop app or a [self-hosted environment](/docs/en/self-hosted-environments) runner can set an OTLP endpoint in the environment it starts Claude Code in. Claude Code then removes developer-set variables as it does for managed settings, and keeps the variables that the app or runner set. Requires Claude Code v2.1.251 or later.

## Configuration details

### Common configuration variables

These variables configure exporters, endpoints, and export behavior for all deployments.

If you set a per-signal endpoint or protocol variable, such as `OTEL_EXPORTER_OTLP_METRICS_ENDPOINT`, Claude Code uses it instead of the generic variable for that signal. If you set a per-signal headers variable, such as `OTEL_EXPORTER_OTLP_METRICS_HEADERS`, Claude Code merges it with the generic `OTEL_EXPORTER_OTLP_HEADERS` for that signal.

On machines with managed settings, see [How managed settings lock the OTLP destination](#how-managed-settings-lock-the-otlp-destination) for what Claude Code removes.

| Environment Variable | Description | Example Values |
| - | - | - |
| `CLAUDE_CODE_ENABLE_TELEMETRY` | Enables telemetry collection (required) | `1` |
| `OTEL_METRICS_EXPORTER` | Metrics exporter types, comma-separated. Use `none` to disable | `console`, `otlp`, `prometheus`, `none` |
| `OTEL_LOGS_EXPORTER` | Logs/events exporter types, comma-separated. Use `none` to disable | `console`, `otlp`, `none` |
| `OTEL_EXPORTER_OTLP_PROTOCOL` | Protocol for OTLP exporter, applies to all signals. Defaults to `http/protobuf` for a valid `http://` or `https://` endpoint. For a gRPC endpoint such as `http://localhost:4317`, set this to `grpc`. The default requires Claude Code v2.1.323 or later | `grpc`, `http/json`, `http/protobuf` |
| `OTEL_EXPORTER_OTLP_ENDPOINT` | OTLP collector endpoint for all signals | `http://localhost:4317` |
| `OTEL_EXPORTER_OTLP_METRICS_PROTOCOL` | Protocol for metrics, overrides general setting | `grpc`, `http/json`, `http/protobuf` |
| `OTEL_EXPORTER_OTLP_METRICS_ENDPOINT` | OTLP metrics endpoint, overrides general setting | `http://localhost:4318/v1/metrics` |
| `OTEL_EXPORTER_OTLP_LOGS_PROTOCOL` | Protocol for logs, overrides general setting | `grpc`, `http/json`, `http/protobuf` |
| `OTEL_EXPORTER_OTLP_LOGS_ENDPOINT` | OTLP logs endpoint, overrides general setting | `http://localhost:4318/v1/logs` |
| `OTEL_EXPORTER_OTLP_HEADERS` | Authentication headers for OTLP | `Authorization=Bearer token` |
| `OTEL_EXPORTER_OTLP_METRICS_HEADERS` | Authentication headers for metrics, merged with the general headers | `Authorization=Bearer token` |
| `OTEL_EXPORTER_OTLP_LOGS_HEADERS` | Authentication headers for logs, merged with the general headers | `Authorization=Bearer token` |
| `OTEL_METRIC_EXPORT_INTERVAL` | Export interval in milliseconds (default: 60000) | `5000`, `60000` |
| `OTEL_LOGS_EXPORT_INTERVAL` | Logs export interval in milliseconds (default: 5000) | `1000`, `10000` |
| `OTEL_LOG_USER_PROMPTS` | Enable logging of user prompt content (default: disabled) | `1` to enable |
| `OTEL_LOG_ASSISTANT_RESPONSES` | Enable logging of assistant response text on `assistant_response` events (default: disabled). When unset, falls back to the value of `OTEL_LOG_USER_PROMPTS` | `1` to enable, `0` to keep redacted |
| `OTEL_LOG_TOOL_DETAILS` | Enable logging of tool parameters in tool events and span attributes: Bash commands, [MCP server and tool names](#audit-mcp-activity), skill names, user-authored workflow names, and tool input (default: disabled). Some span attributes, such as `tool_name`, carry MCP server and tool names whatever you set. In [sessions Claude Desktop owns](#tool-decision-event), `tool_decision`/`tool_result` events still include `mcp_server_name`/`mcp_tool_name` for its in-process servers. See [other details it adds](#security-and-privacy) | `1` to enable, `0` to hide third-party plugin and skill names that can appear in [`plugin.name` and `skill.name`](#cost-counter) when unset |
| `OTEL_LOG_TOOL_CONTENT` | Enable logging of tool content in the [`tool.output` span event](#tool-output-span-event) (default: disabled). Span attributes carry tool content under [their own gates](#new-context-gates). Requires [tracing](#traces-beta). Content is truncated at the content limit (60 KB by default) | `1` to enable |
| `OTEL_LOG_MANAGED_SETTINGS` | Add the redacted managed settings, and a SHA-256 digest of the settings before redaction, to [managed settings resolved](#managed-settings-resolved-event) events (default: disabled). A value in project or local settings doesn't turn it on. Requires Claude Code v2.1.274 or later | `1` to enable |
| `OTEL_LOG_RAW_API_BODIES` | Emit the full Anthropic Messages API request and response JSON as `api_request_body` / `api_response_body` log events (default: disabled). Bodies can include the entire conversation history. Enabling this implies consent to everything `OTEL_LOG_USER_PROMPTS`, `OTEL_LOG_TOOL_DETAILS`, and `OTEL_LOG_TOOL_CONTENT` would reveal. In [Code Mode](/docs/en/code-mode#trace-calls-from-code), your backend can receive output through the last two that the bodies lack | `1` for inline bodies truncated at the content limit (60 KB by default), or `file:<dir>` for untruncated bodies on disk with a `body_ref` pointer in the event |
| `CLAUDE_CODE_OTEL_CONTENT_MAX_LENGTH` | Content limit: the maximum length of content-bearing attributes such as model responses, tool content, system prompts, and raw API bodies, truncation marker included, in UTF-16 code units (default: 61440, i.e. 60 KB). The default is sized for backends that cap attribute values at 64 KB; raise it only if your backend accepts larger values, or lower it to cut telemetry volume. When an OpenTelemetry SDK attribute limit, `OTEL_ATTRIBUTE_VALUE_LENGTH_LIMIT` or one of its logrecord and span variants, is set lower, Claude Code truncates at that smaller value so the `[TRUNCATED ...]` marker stays within the SDK limit | `262144` |
| `OTEL_RESOURCE_INCLUDE_HOST` | Add the machine's name and ID to the resource attributes of metrics, events, and traces (default: disabled). See [Identify the machine a session ran on](#identify-the-machine-a-session-ran-on). Requires Claude Code v2.1.326 or later | `1` to enable |
| `OTEL_EXPORTER_OTLP_METRICS_TEMPORALITY_PREFERENCE` | Metrics temporality preference (default: `delta`). Set to `cumulative` if your backend expects cumulative temporality | `delta`, `cumulative` |
| `CLAUDE_CODE_OTEL_HEADERS_HELPER_DEBOUNCE_MS` | Interval for refreshing dynamic headers (default: 1740000ms / 29 minutes) | `900000` |

### mTLS authentication

How you configure client certificates for the OTLP exporter depends on the OTLP protocol in use for that signal, set via `OTEL_EXPORTER_OTLP_PROTOCOL` or the per-signal override. The same configuration applies to metrics, logs, and traces.

| Protocol | Client certificate variables | Trust the collector's CA with |
| :- | :- | :- |
| `http/protobuf`, `http/json` | `CLAUDE_CODE_CLIENT_CERT`, `CLAUDE_CODE_CLIENT_KEY`, and optionally `CLAUDE_CODE_CLIENT_KEY_PASSPHRASE`. See [Network configuration](/docs/en/network-config#mtls-authentication) | `NODE_EXTRA_CA_CERTS` |
| `grpc` | `OTEL_EXPORTER_OTLP_CLIENT_KEY` and `OTEL_EXPORTER_OTLP_CLIENT_CERTIFICATE`, or the per-signal variants such as `OTEL_EXPORTER_OTLP_METRICS_CLIENT_KEY` to use a different certificate per signal | `OTEL_EXPORTER_OTLP_CERTIFICATE` |

For a session that exports to the [Enterprise Admin Console's collector](#administrator-configuration), use the variables in the `http/protobuf`, `http/json` row, whichever protocol you chose in the console. Claude Code ignores the variables in the `grpc` row for that collector, including `OTEL_EXPORTER_OTLP_CERTIFICATE`. If the collector uses a private CA, [set `NODE_EXTRA_CA_CERTS`](/docs/en/network-config#custom-ca-certificates) to trust it.

### Metrics cardinality control

The following environment variables control which attributes are included in metrics and events to manage cardinality:

| Environment Variable | Description | Default Value | Value to Override Default |
| - | - | - | - |
| `OTEL_METRICS_INCLUDE_SESSION_ID` | Include session.id and cloud sessions' ccr.session.id attributes in metrics and events | `true` | `false` |
| `OTEL_METRICS_INCLUDE_VERSION` | Include app.version attribute in metrics and events | `false` | `true` |
| `OTEL_METRICS_INCLUDE_ACCOUNT_UUID` | Include user.account_uuid and user.account_id attributes in metrics and events | `true` | `false` |
| `OTEL_METRICS_INCLUDE_ENTRYPOINT` | Include app.entrypoint attribute in metrics and events | `false` | `true` |
| `OTEL_METRICS_INCLUDE_RESOURCE_ATTRIBUTES` | Include keys from `OTEL_RESOURCE_ATTRIBUTES` as attributes on metric datapoints and events | `true` | `false` |
| `OTEL_METRICS_INCLUDE_REPOSITORY` | Include `vcs.*` [repository identity attributes](#repository-attributes) on metrics and events. Requires Claude Code v2.1.269 or later | `false` | `true` |

### Identify the machine a session ran on

To see which machine each session ran on, set `OTEL_RESOURCE_INCLUDE_HOST=1` on Claude Code v2.1.326 or later. Set it under `env` in [managed settings](/docs/en/managed-settings) or user settings, or in the shell you start `claude` from, not in [project or local settings](/docs/en/settings-reference#variables-claude-code-ignores-in-env).

The following example sets it in a settings file:

```json theme={null}
{
  "env": {
    "OTEL_RESOURCE_INCLUDE_HOST": "1"
  }
}
```

The attributes `host.name` and `host.id` then appear in the resource block of metrics, events, and traces, not on metric datapoints:

* `host.name`: the machine's host name
* `host.id`: the operating system's machine ID, not hashed. That's the contents of `/etc/machine-id` on Linux, `IOPlatformUUID` on macOS, and the `MachineGuid` registry value on Windows. It's left out when Claude Code can't read one, for example in a container whose image has no machine ID.

Both attributes name the machine that Claude Code runs on. In a container, `host.name` is the container's own host name. To name the machine that runs the container, declare the name yourself in [`OTEL_RESOURCE_ATTRIBUTES`](#multi-team-organization-support).

#### Troubleshoot missing host attributes

If `host.name` and `host.id` are missing, check where and when you set `OTEL_RESOURCE_INCLUDE_HOST` and what started the session:

* **The session's Claude Code is older than v2.1.326**: update it
* **You set the variable only in project or local settings**: set it in managed settings, user settings, or your shell. Run `/status` in a terminal session to see which variables Claude Code ignored.
* **The variable is `0` in a managed or user settings file**: if you set `1` [in your shell or in a lower-precedence file](/docs/en/settings-reference#how-env-values-interact-with-your-shell), the `0` still applies. Change the `0`, or ask your administrator if it's in managed settings.
* **You set the variable after the session started**: start a new session, because Claude Code reads it once at startup
* **The desktop app started the session**: a local session gets some variables from your shell profile, but not this one, so set it in managed or user settings. For a Desktop SSH session, set it on the remote machine: see [Attribute telemetry to Desktop SSH sessions](#attribute-telemetry-to-desktop-ssh-sessions).
* **The session is a cloud session in an Anthropic-hosted environment**: the attributes aren't added there. To tell cloud sessions apart, see [Attribute telemetry to cloud sessions](#attribute-telemetry-to-cloud-sessions).

Then check your exporter and endpoint variables and how your backend shows resource attributes:

* **Any exporter variable lists `console`**: remove `console` from `OTEL_METRICS_EXPORTER`, `OTEL_LOGS_EXPORTER`, and `OTEL_TRACES_EXPORTER`, and the attributes arrive at your other exporters
* **A per-signal endpoint variable, such as `OTEL_EXPORTER_OTLP_METRICS_ENDPOINT`, isn't a URL**: write a bare `10.0.0.1:4317` as a URL, such as `http://10.0.0.1:4317`
* **Your metrics backend doesn't surface resource attributes**: with the `prometheus` exporter, look for the `host_name` and `host_id` labels of the `target_info` metric. Otherwise, look in the resource block of events and traces, or declare the name yourself in [`OTEL_RESOURCE_ATTRIBUTES`](#multi-team-organization-support), which by default also reaches metric datapoints.

### Traces (beta)

Distributed tracing exports spans that link a user prompt to the API requests and tool executions it triggers.

Tracing is off by default. To enable it, set both `CLAUDE_CODE_ENABLE_TELEMETRY=1` and `CLAUDE_CODE_ENHANCED_TELEMETRY_BETA=1`, then set `OTEL_TRACES_EXPORTER` to choose where spans are sent. Traces reuse the [common OTLP configuration](#common-configuration-variables) for endpoint, protocol, headers, and [mTLS](#mtls-authentication). On machines with managed settings, Claude Code [may remove developer-set per-signal credentials and endpoints](#how-managed-settings-lock-the-otlp-destination) at startup.

| Environment Variable | Description | Example Values |
| - | - | - |
| `CLAUDE_CODE_ENHANCED_TELEMETRY_BETA` | Enable span tracing (required). `ENABLE_ENHANCED_TELEMETRY_BETA` is also accepted | `1` |
| `OTEL_TRACES_EXPORTER` | Traces exporter types, comma-separated. Use `none` to disable | `console`, `otlp`, `none` |
| `OTEL_EXPORTER_OTLP_TRACES_PROTOCOL` | Protocol for traces, overrides `OTEL_EXPORTER_OTLP_PROTOCOL` | `grpc`, `http/json`, `http/protobuf` |
| `OTEL_EXPORTER_OTLP_TRACES_ENDPOINT` | OTLP traces endpoint, overrides `OTEL_EXPORTER_OTLP_ENDPOINT` | `http://localhost:4318/v1/traces` |
| `OTEL_EXPORTER_OTLP_TRACES_HEADERS` | Authentication headers for traces, merged with `OTEL_EXPORTER_OTLP_HEADERS` | `Authorization=Bearer token` |
| `OTEL_TRACES_EXPORT_INTERVAL` | Span batch export interval in milliseconds (default: 5000) | `1000`, `10000` |

Spans redact user prompt text, tool input details, and tool content by default. Set `OTEL_LOG_USER_PROMPTS=1`, `OTEL_LOG_TOOL_DETAILS=1`, and `OTEL_LOG_TOOL_CONTENT=1` to include them.

When tracing is active, Claude Code can pass W3C trace context to the services and commands it calls, so they can add their own spans to Claude Code's trace:

* **Model requests**: Claude Code adds the `traceparent` header to requests from your conversation and subagents sent directly to the Anthropic API, or to Claude Platform on AWS with `ANTHROPIC_AWS_BASE_URL` unset. On Amazon Bedrock, Google Cloud's Agent Platform, Microsoft Foundry, or Claude Platform on AWS with `ANTHROPIC_AWS_BASE_URL` set, add it by setting `CLAUDE_CODE_PROPAGATE_TRACEPARENT=1`. The header contains the `claude_code.llm_request` span's context.
* **MCP requests over `http` or `sse`**: by default, Claude Code adds the `traceparent` header to these requests only when `ANTHROPIC_BASE_URL` is unset or points at the Anthropic API.
* **Local commands**: by default, Claude Code sets the `TRACEPARENT` environment variable only when `ANTHROPIC_BASE_URL` is unset or points at the Anthropic API. Commands that get it include Bash, PowerShell, hook, and status line commands. For a Bash or PowerShell command that Claude runs, the variable contains the `claude_code.tool.execution` span's context.

If `ANTHROPIC_BASE_URL` points at a proxy that accepts unrecognized headers, set `CLAUDE_CODE_PROPAGATE_TRACEPARENT=1` to pass trace context to model requests, `http` and `sse` MCP requests, and local commands.

In Agent SDK and non-interactive sessions started with `-p`, Claude Code also reads `TRACEPARENT` and `TRACESTATE` from its own environment when starting each interaction span. This lets an embedding process pass its active W3C trace context into the subprocess so Claude Code's spans appear as children of the caller's distributed trace. Interactive sessions ignore inbound `TRACEPARENT` to avoid accidentally inheriting ambient values from CI or container environments.

The inbound trace context also applies to [events](#events). In Agent SDK and `-p` sessions with `TRACEPARENT` set, each OTLP event log record carries `trace_id` and `span_id` values that join it to your application's trace, even when the traces exporter isn't configured, so your logging backend can correlate events with the rest of the trace.

#### Span hierarchy

A user prompt that starts a turn opens a `claude_code.interaction` root span. API calls, tool calls, and hook executions are recorded as that span's children.

Tool spans have two child spans of their own: one for the time spent waiting on a permission decision and one for the execution itself. When the Agent tool, or legacy Task tool, spawns a subagent, the subagent's API and tool spans nest under that tool call's `claude_code.tool.execution` span.

In Code Mode, [calls from code](/docs/en/code-mode#trace-calls-from-code) nest under the `REPL` tool's `claude_code.tool.execution` span.

```text theme={null}
claude_code.interaction
├── claude_code.llm_request
├── claude_code.hook                    (requires detailed beta tracing)
└── claude_code.tool
    ├── claude_code.tool.blocked_on_user
    └── claude_code.tool.execution
        └── (Agent tool) subagent claude_code.llm_request / claude_code.tool spans
```

In Agent SDK and `claude -p` sessions, `claude_code.interaction` itself becomes a child of the caller's span when `TRACEPARENT` is set in the environment.

When a `PreToolUse` hook [defers a tool call](/docs/en/hooks#defer-a-tool-call-for-later), Claude Code saves the trace context of the turn that deferred it. When you resume the session and the tool re-runs, the tool's spans join that earlier turn's trace as children of the turn's `claude_code.interaction` span.

#### Span IDs on events

To match a [`tool_decision`](#tool-decision-event) or [`tool_result`](#tool-result-event) event to its `claude_code.tool` span, join on the `tool_use_id` attribute.

With [tracing](#traces-beta) on, an [event](#events) emitted while a span is active carries that span's `trace_id` and `span_id`.

For example, these events carry the following spans' IDs:

* **`tool_decision`**: the tool call's `claude_code.tool.blocked_on_user` span, when a permission rule, the permission mode, an answer to a permission prompt in the terminal, or an Agent SDK [`canUseTool` callback](/docs/en/agent-sdk/user-input) decides the call
* **`tool_result` in the main session, outside [subagents](/docs/en/sub-agents) and [Code Mode](/docs/en/code-mode)**: the `claude_code.interaction` span

#### Span attributes

Every span carries the [standard attributes](#standard-attributes) plus a `span.type` attribute matching its name. The tables below list the additional attributes set on each span. The `llm_request`, `tool.execution`, and `hook` spans set OpenTelemetry status `ERROR` when they record a failure; the other spans always end with status `UNSET`.

On Claude Code v2.1.300 or later, spans also include these OpenTelemetry GenAI semantic convention attributes:

* `gen_ai.conversation.id`: the session ID on the main session's spans, or the subagent's `agent_id` on a subagent's spans, regardless of the `OTEL_METRICS_INCLUDE_SESSION_ID` setting. Most [in-process teammate](/docs/en/agent-teams#choose-a-display-mode) spans omit the attribute. Some spans from a subagent or an in-process teammate include the session ID.
* `gen_ai.provider.name`: `aws.bedrock` for Amazon Bedrock or its [Mantle endpoint](/docs/en/amazon-bedrock#use-the-mantle-endpoint), `gcp.vertex_ai` for Google Cloud's Agent Platform, and `anthropic` otherwise.

**`claude_code.interaction`**

| Attribute | Description | Gated by |
| - | - | - |
| `user_prompt` | Prompt text. Value is `<REDACTED>` unless the gate is set | `OTEL_LOG_USER_PROMPTS` |
| `user_prompt_length` | Prompt length in characters | |
| `interaction.sequence` | 1-based counter of interactions, counted per Claude Code process rather than per session, as described for [`event.sequence`](#event-correlation-attributes) | |
| `parent.source` | How the span got its trace parent: `env` when it parented under an inbound `TRACEPARENT`, `none` when it started its own trace | |
| `interaction.duration_ms` | Wall-clock duration of the turn | |

**`claude_code.llm_request`**

| Attribute | Description | Gated by |
| - | - | - |
| `model` | Model identifier | |
| `gen_ai.system` | Always `anthropic`. OpenTelemetry GenAI semantic convention | |
| `gen_ai.request.model` | Same value as `model`. OpenTelemetry GenAI semantic convention | |
| `query_source` | Subsystem that issued the request, such as `repl_main_thread` or a subagent name | `ENABLE_BETA_TRACING_DETAILED` |
| `query_source_safe` | Bounded form of `query_source`, emitted whether or not detailed beta tracing is active, with values such as `repl_main_thread` or `agent.builtin.general-purpose`. `:` becomes `.` and user-named agents appear as `agent.custom` | |
| `agent_id` | Identifier of the subagent or teammate that issued the request. Absent on the main session | |
| `parent_agent_id` | Identifier of the agent that spawned this one. Absent for the main session and for agents spawned directly from it | |
| `workflow.run_id` | Run identifier of the [Workflow](/docs/en/workflows) tool run that spawned this agent, prefixed `wf_`. Absent for agents not spawned by a workflow | |
| `workflow.name` | Name of the workflow that spawned this agent. User-authored names are replaced with `custom` unless the gate is set | `OTEL_LOG_TOOL_DETAILS` |
| `speed` | `fast` or `normal` | |
| `effort` | [Effort level](/docs/en/model-config#adjust-effort-level) applied to the request: `low`, `medium`, `high`, `xhigh`, or `max`. Absent when Claude Code sends no effort level, for example on a model that doesn't support effort. Requires Claude Code v2.1.274 or later | |
| `llm_request.context` | `interaction`, `tool`, or `standalone` depending on the parent span | |
| `duration_ms` | Wall-clock duration including retries | |
| `ttft_ms` | Time from request start until the first event of the API's response stream arrives, in milliseconds. That stream event comes before the first token | |
| `first_content_ms` | Time from request start to the first content block of the successful attempt, in milliseconds. Absent on requests that fell back to the non-streaming path. Requires Claude Code v2.1.268 or later | |
| `input_tokens` | Input token count. Excludes tokens read from or written to the prompt cache, which are reported in `cache_read_tokens` and `cache_creation_tokens` | |
| `output_tokens` | Output token count | |
| `cache_read_tokens` | Tokens read from prompt cache | |
| `cache_creation_tokens` | Tokens written to prompt cache | |
| `gen_ai.usage.input_tokens`, `gen_ai.usage.output_tokens`, `gen_ai.usage.cache_read.input_tokens`, `gen_ai.usage.cache_write.input_tokens` | Token counts. `gen_ai.usage.input_tokens` includes cache reads and writes. Requires Claude Code v2.1.331 or later | |
| `request_id` | API request ID of the final attempt. Same value as that attempt's `request_id` [event correlation attribute](#event-correlation-attributes) | |
| `gen_ai.response.id` | Same value as `request_id`. OpenTelemetry GenAI semantic convention | |
| `client_request_id` | Client-generated `x-client-request-id` of the final attempt | |
| `attempt` | Total attempts made for this request | |
| `success` | `true` or `false` | |
| `status_code` | HTTP status code when the request failed | |
| `error` | Error message when the request failed | |
| `error_class` | Short error class token when the request failed, such as `api_timeout` or `server_overload`. Requires Claude Code v2.1.268 or later | |
| `response.has_tool_call` | `true` when the response contained tool-use blocks | `ENABLE_BETA_TRACING_DETAILED` |
| `stop_reason` | API response `stop_reason`, such as `end_turn`, `tool_use`, `max_tokens`, `stop_sequence`, `pause_turn`, or `refusal` | |
| `gen_ai.response.finish_reasons` | Same value as `stop_reason`, wrapped in a string array. OpenTelemetry GenAI semantic convention | |
| `refusal_category` | [Category](#api-refusal-event) of a refused request, when available. Requires Claude Code v2.1.341 or later | |

Each retry attempt is also recorded as a `gen_ai.request.attempt` span event with `attempt` and `client_request_id` attributes. From v2.1.349, when Claude Code logs several [`api_request` events](#api-request-event) for one request's attempts, each token count on the `claude_code.llm_request` span is the sum across those events.

**`claude_code.tool`**

| Attribute | Description | Gated by |
| - | - | - |
| `tool_name` | Tool name | |
| `tool_name_safe` | Form of `tool_name` that carries no user-chosen names. Built-in tool names pass verbatim. MCP tool names appear as `mcp_other`, except tool names matching a few fixed shapes, such as `playwright` tools named `browser_*`, which pass verbatim. Requires Claude Code v2.1.268 or later | |
| `bash_command_class` | For the Bash tool: category from a fixed list, such as `vcs` or `package_manager`, for the command's first program after wrappers such as `sudo`. `other` for a program outside the list, `unparsed` when the line can't be parsed. Requires Claude Code v2.1.268 or later | |
| `bash_argv0` | For the Bash tool: the command's first program, such as `git`, after wrappers such as `sudo`. `other` for a program outside the `bash_command_class` list. Requires Claude Code v2.1.268 or later | |
| `duration_ms` | Wall-clock duration including permission wait and execution | |
| `agent_id` | Identifier of the subagent or teammate that ran the tool. Absent on the main session | |
| `parent_agent_id` | Identifier of the agent that spawned this one. Absent for the main session and for agents spawned directly from it | |
| `workflow.run_id` | Run identifier of the Workflow tool run that spawned this agent, prefixed `wf_`. Absent for agents not spawned by a workflow | |
| `workflow.name` | Name of the workflow that spawned this agent. User-authored names are replaced with `custom` unless the gate is set | `OTEL_LOG_TOOL_DETAILS` |
| `tool_use_id` | The model's `tool_use` block id for this call, or an ID that Claude Code generates for a [call from code](/docs/en/code-mode#monitor-code-mode-with-opentelemetry) in Code Mode. Matches the `tool_use_id` on the [tool_result](#tool-result-event) and [tool_decision](#tool-decision-event) events and in hook payloads, so you can join the span to those records | |
| `gen_ai.tool.call.id` | Same value as `tool_use_id`. OpenTelemetry GenAI semantic convention | |
| `anthropic.mcp.server.name`, `gen_ai.tool.name` | The `<server>` and `<tool>` parts of an `mcp__<server>__<tool>` name. For other tools, `gen_ai.tool.name` matches `tool_name`. Requires Claude Code v2.1.300 or later | |
| `file_path` | Target file path for Read, Edit, and Write tools | `OTEL_LOG_TOOL_DETAILS` |
| `full_command` | Command string for the Bash tool | `OTEL_LOG_TOOL_DETAILS` |
| `skill_name` | Skill name for the Skill tool | `OTEL_LOG_TOOL_DETAILS` |
| `subagent_type` | Subagent type for the Agent tool or legacy Task tool | `OTEL_LOG_TOOL_DETAILS` |

**`tool.output` span event on `claude_code.tool`**

If you set `OTEL_LOG_TOOL_CONTENT=1`, Read and Bash calls can record a `tool.output` span event on the `claude_code.tool` span. Edit and Write calls record one only when you also set `OTEL_LOG_TOOL_DETAILS=1`. That variable isn't scoped to those two tools, so check its [row in the configuration table](#common-configuration-variables) for the arguments it adds elsewhere.

MCP tools, WebFetch, and WebSearch record this event too, on Claude Code v2.1.283 or later.

Claude Code writes this event from a tool call's successful return, so a call that raises an error records nothing, whatever the tool. Among the calls that do return, it records no `tool.output` event for:

* A call to any tool other than Read, Edit, Write, Bash, WebFetch, WebSearch, and MCP tools
* A Read that returns anything other than file text, such as an image or a PDF
* An Edit or Write call, unless you also set `OTEL_LOG_TOOL_DETAILS=1`
* A WebFetch or WebSearch call that Claude Code moved to the background while it ran so that a waiting message could reach Claude. The result that arrives later isn't recorded either

The event carries these attributes, each truncated at the content limit (60 KB by default). `Gated by` names the variable an attribute needs on top of `OTEL_LOG_TOOL_CONTENT=1`.

| Attribute | Description | Gated by |
| - | - | - |
| `content` | Text the Read tool returned, or the text a Write call was asked to write | `OTEL_LOG_TOOL_DETAILS` for the Write tool |
| `output` | For the Bash tool, the command's combined output, with stderr interleaved into stdout. For an MCP tool, WebFetch, or WebSearch, the result prepared for Claude: text blocks joined by newlines, with an image or document replaced by a placeholder such as `[image]` | |
| `diff` | Structured patch the Edit tool applied | `OTEL_LOG_TOOL_DETAILS` |
| `file_path` | Target file path for the Read, Edit, and Write tools, repeating the span attribute of the same name | `OTEL_LOG_TOOL_DETAILS` |
| `bash_command` | Command string for the Bash tool | `OTEL_LOG_TOOL_DETAILS` |

The parent span's `tool_name` attribute tells you which tool an event came from. An attribute cut at the content limit is accompanied by `<attribute>_truncated` and `<attribute>_original_length`.

**`claude_code.tool.blocked_on_user`**

| Attribute | Description | Gated by |
| - | - | - |
| `tool_name`, `tool_name_safe`, `tool_use_id`, `gen_ai.tool.call.id` | Same values as on the parent `claude_code.tool` span. Requires Claude Code v2.1.346 or later | |
| `duration_ms` | Time spent waiting for the permission decision | |
| `decision` | `accept`, `reject`, or `cancelled`, where `cancelled` means Claude Code stopped waiting for a permission decision on the tool call and didn't run it | |
| `source` | For an `accept` or `reject`, where the decision came from, such as `config`, `hook`, or `user_temporary`, with the meanings given under the [Tool decision event](#tool-decision-event). For a `cancelled`, what ended the wait before any decision was made, such as `user_abort` | |

A `cancelled` decision with `source` `user_abort` means a message needing immediate delivery interrupted the turn while the permission prompt or [auto mode](/docs/en/permission-modes#eliminate-prompts-with-auto-mode) check was pending. For example, during an auto mode check, the user had a message queued and [sent it immediately](/docs/en/interactive-mode#when-claude-code-sends-what-you-queued).

**`claude_code.tool.execution`**

| Attribute | Description | Gated by |
| - | - | - |
| `tool_name`, `tool_name_safe` | Same values as on the parent `claude_code.tool` span. Requires Claude Code v2.1.346 or later | |
| `duration_ms` | Time spent running the tool body | |
| `tool_use_id` | Same value as on the parent `claude_code.tool` span | |
| `gen_ai.tool.call.id` | Same value as `tool_use_id`. OpenTelemetry GenAI semantic convention | |
| `success` | `true` or `false` | |
| `error` | Error category string when execution failed, such as `Error:ENOENT` or `ShellError`. Contains the full error message instead when the gate is set | `OTEL_LOG_TOOL_DETAILS` |
| `error_class` | The error category in identifier form, with characters outside letters, digits, and underscores replaced by `_`, such as `Error_ENOENT` or `ShellError`. Carries the category even when `error` carries the full message. Requires Claude Code v2.1.268 or later | |

**`claude_code.hook`**

This span appears only when detailed beta tracing is active, which requires `ENABLE_BETA_TRACING_DETAILED=1` and `BETA_TRACING_ENDPOINT`, a pair that also [changes where your logs and traces go](/docs/en/env-vars#variables). Set the pair in your shell, user settings, or managed settings; both variables are ignored in [project and local settings](/docs/en/settings-reference#variables-claude-code-ignores-in-env).

In interactive CLI sessions, detailed beta tracing also requires your organization to be allowlisted for the feature. Agent SDK and non-interactive `-p` sessions don't require allowlisting.

> [!WARNING]
>
> Set `ENABLE_BETA_TRACING_DETAILED` only for debugging, not in production. Detailed beta tracing has a high export volume, and its [content attributes](#new-context-gates) aren't part of the stable span schema.

| Attribute | Description | Gated by |
| - | - | - |
| `hook_event` | Hook event type, such as `PreToolUse` | |
| `hook_name` | Full hook name, such as `PreToolUse:Write` | |
| `num_hooks` | Number of matching hook commands executed | |
| `hook_definitions` | JSON-serialized hook configuration | `OTEL_LOG_TOOL_DETAILS` |
| `duration_ms` | Wall-clock duration of all matching hooks | |
| `num_success` | Count of hooks that completed successfully | |
| `num_blocking` | Count of hooks that returned a blocking decision | |
| `num_non_blocking_error` | Count of hooks that failed without blocking | |
| `num_cancelled` | Count of hooks cancelled before completion | |

**Content attributes under detailed beta tracing**

> [!NOTE]
>
> Additional content-bearing attributes such as `new_context`, `system_reminders`, `system_prompt_preview`, `user_system_prompt`, `tool_input`, and `response.model_output` are emitted only when detailed beta tracing is active. They are not part of the stable span schema.

These attributes appear on the spans below, and `Gated by` names the variable an attribute needs on top of detailed beta tracing. Values longer than the content limit (60 KB by default) are truncated.

| Attribute | Span | Description | Gated by |
| - | - | - | - |
| `new_context` | `claude_code.interaction` | The user prompt | `OTEL_LOG_USER_PROMPTS` |
| `new_context` | `claude_code.llm_request` | The new user messages and tool results sent with the request | `OTEL_LOG_USER_PROMPTS` |
| `system_reminders` | `claude_code.llm_request` | The text of the [system reminders](/docs/en/glossary#system-reminder) among the request's new messages | `OTEL_LOG_USER_PROMPTS` |
| `system_prompt_preview` | `claude_code.llm_request` | First 500 characters of the complete system prompt sent with the request | `OTEL_LOG_USER_PROMPTS` |
| `user_system_prompt` | `claude_code.llm_request` | Only the system prompt text you provide via the `systemPrompt` SDK option or `--system-prompt` and `--append-system-prompt` flags. Emitted once per session rather than per request | `OTEL_LOG_USER_PROMPTS` |
| `response.model_output` | `claude_code.llm_request` | Text of the model's response to the request | `OTEL_LOG_USER_PROMPTS` |
| `new_context` | `claude_code.tool` | The tool call's result. Absent for `REPL` and `Poll`, the tools that run [Code Mode](/docs/en/code-mode#trace-calls-from-code) code and return its output | `OTEL_LOG_TOOL_CONTENT` |
| `tool_input` | `claude_code.tool` | The tool call's serialized input | `OTEL_LOG_TOOL_DETAILS` |

Under detailed beta tracing with `OTEL_LOG_USER_PROMPTS=1`, Claude Code also emits a `claude_code.system_prompt` event that carries the complete system prompt, truncated at the content limit. It arrives the first time a session sends each distinct system prompt, and again after compaction.

### Dynamic headers

For enterprise environments that require dynamic authentication, you can configure a script to generate headers dynamically. Dynamic headers apply only to the `http/protobuf` and `http/json` protocols. With the `grpc` protocol, Claude Code uses only the static headers variables, `OTEL_EXPORTER_OTLP_HEADERS` and its per-signal variants.

#### Settings configuration

To generate headers with your own script, set the `otelHeadersHelper` key in your `.claude/settings.json` to the absolute path of an executable file or to a shell command line with arguments:

```json theme={null}
{
  "otelHeadersHelper": "/path/to/generate-otel-headers.sh"
}
```

On Windows, quote a path that contains spaces inside the JSON value.

#### Script requirements

The script must output valid JSON with string key-value pairs representing HTTP headers:

```bash theme={null}
#!/bin/bash
# Example: Multiple headers
echo "{\"Authorization\": \"Bearer $(get-token.sh)\", \"X-API-Key\": \"$(get-api-key.sh)\"}"
```

If the helper fails or prints output that doesn't meet these requirements, your telemetry backend receives nothing from the session until the helper works again. To find and fix the cause, see the [`otelHeadersHelper failed` warning](/docs/en/errors#otelheadershelper-failed).

#### Refresh behavior

Claude Code reruns the headers helper script every 29 minutes by default to refresh tokens. To change the interval, set the `CLAUDE_CODE_OTEL_HEADERS_HELPER_DEBOUNCE_MS` environment variable.

### Multi-team organization support

To tell teams or departments apart in your telemetry, add custom attributes with the `OTEL_RESOURCE_ATTRIBUTES` environment variable:

```bash theme={null}
# Add custom attributes for team identification
export OTEL_RESOURCE_ATTRIBUTES="department=engineering,team.id=platform,cost_center=eng-123"
```

By default, Claude Code sends these attributes in the OTLP resource block and on metric datapoints and events. High-cardinality values on datapoints increase storage cost in your metrics backend. To send custom attributes in the resource block only, set [`OTEL_METRICS_INCLUDE_RESOURCE_ATTRIBUTES=false`](#metrics-cardinality-control).

When a custom key matches a [standard attribute](#standard-attributes) that Claude Code sets, such as `user.id`, Claude Code keeps the built-in value in datapoints and events. However, you can replace `client.platform` and the [repository attributes](#repository-attributes) with a custom value.

#### Format custom attributes

Write `OTEL_RESOURCE_ATTRIBUTES` as comma-separated key=value pairs that follow these rules:

* **Allowed characters**: only US-ASCII characters excluding control characters, whitespace, double quotes, commas, semicolons, and backslashes
* **Special characters**: in a value, percent-encode characters outside the allowed range and write `=` as `%3D`

To include a space in a value, write it as `%20`:

```bash theme={null}
export OTEL_RESOURCE_ATTRIBUTES="org.name=Example%20Organization"
```

### Set custom attributes in Desktop local sessions

To label telemetry from local [Code tab](/docs/en/desktop) sessions, set custom attributes, a service name, or both in the `env` block of a Claude Code [MDM policy or managed settings file](/docs/en/managed-settings#choose-a-delivery-mechanism).

For example, to set a department and a service name:

```json managed-settings.json theme={null}
{
  "env": {
    "OTEL_RESOURCE_ATTRIBUTES": "department=engineering",
    "OTEL_SERVICE_NAME": "engineering-claude-code"
  }
}
```

Local sessions use these two variables from that `env` block when both of these are true:

* The policy or file doesn't set the [`policyHelper`](/docs/en/settings-reference#policyhelper) key
* Developers use Claude Desktop v4.20458.0 or later with a Claude account

To see which values apply when you use more than one managed source, read [how they combine](/docs/en/managed-settings#how-claude-code-combines-managed-sources).

If no managed source sets either variable, Claude Code [ignores them](/docs/en/settings-reference#how-env-values-interact-with-your-shell) in user, project, or local settings files, because Desktop sets both itself in local Code tab sessions.

### Attribute telemetry to Desktop SSH sessions

To see which remote machine a [Desktop SSH session](/docs/en/desktop-ssh) ran on, either set [`OTEL_RESOURCE_INCLUDE_HOST=1`](#identify-the-machine-a-session-ran-on) or [name each machine in a custom attribute](#name-each-remote-machine-in-a-custom-attribute). Choose the custom attribute if you need the name on metric datapoints: with `OTEL_RESOURCE_INCLUDE_HOST=1`, `host.name` appears in the resource block only.

Set `OTEL_RESOURCE_INCLUDE_HOST` on the remote machine, in the `env` block that turns telemetry on, in the [managed settings file the session reads](/docs/en/desktop#managed-settings). The [copy of Claude Code that the session runs](/docs/en/desktop-ssh-admin#files-and-processes-on-the-remote-machine) must be v2.1.326 or later. If `host.name` and `host.id` don't arrive, see [Troubleshoot missing host attributes](#troubleshoot-missing-host-attributes).

#### Name each remote machine in a custom attribute

On each remote machine, add [`OTEL_RESOURCE_ATTRIBUTES`](#multi-team-organization-support) to the `env` block that turns telemetry on, in the [managed settings file the session reads](/docs/en/desktop#managed-settings). Write the name out in each machine's file. Claude Code doesn't expand the value, so `host.name=$(hostname)` arrives as those characters.

The following example names the machine `build-7`:

```json theme={null}
{
  "env": {
    "CLAUDE_CODE_ENABLE_TELEMETRY": "1",
    "OTEL_METRICS_EXPORTER": "otlp",
    "OTEL_LOGS_EXPORTER": "otlp",
    "OTEL_EXPORTER_OTLP_PROTOCOL": "grpc",
    "OTEL_EXPORTER_OTLP_ENDPOINT": "http://collector.example.com:4317",
    "OTEL_RESOURCE_ATTRIBUTES": "host.name=build-7"
  }
}
```

`host.name` arrives in the resource block and, by default, on metric datapoints and events. Desktop SSH sessions and the CLI on that machine both send it. To keep it off datapoints, see [Multi-team organization support](#multi-team-organization-support).

If the name that you set in `OTEL_RESOURCE_ATTRIBUTES` doesn't arrive, check for one of these causes:

* **You set it on the computer that runs Desktop**: Desktop doesn't pass a value you set there to the SSH session
* **You exported it in `/etc/profile` or another file that only login shells read**: the name arrives when you run `claude` from a login shell, but not in a Desktop SSH session. Desktop doesn't start Claude Code through a login shell. Set the variable under `env` in the [managed settings file](/docs/en/desktop#managed-settings) on the remote machine instead.
* **A value has a space inside it**: Claude Code can then leave `host.name` off events and datapoints. To see which value has the space, run `/status` in a terminal session on the remote machine. [Take the space out of the value](#multi-team-organization-support).
* **Something else already sets the variable**: in a session that the desktop app starts, a variable already set in the launch environment [can take precedence over settings files](/docs/en/settings-reference#how-env-values-interact-with-your-shell). The [debug log](/docs/en/debug-your-config) can name an ignored variable. When a third-party Desktop deployment [names an OTLP endpoint](#how-managed-settings-lock-the-otlp-destination) in the environment it provides, that environment carries Desktop's own `OTEL_RESOURCE_ATTRIBUTES`.

### Example configurations

Set these environment variables before running `claude`. Each scenario below shows a complete configuration, and each variable is described under [Common configuration variables](#common-configuration-variables). To confirm a configuration took effect, check your backend for the `claude_code.session.count` metric after starting a session; the [Quick start](#quick-start) covers logs-only verification and what to check when nothing arrives.

For console debugging with a 1-second export interval:

```bash theme={null}
export CLAUDE_CODE_ENABLE_TELEMETRY=1
export OTEL_METRICS_EXPORTER=console
export OTEL_METRIC_EXPORT_INTERVAL=1000
```

For OTLP over gRPC:

```bash theme={null}
export CLAUDE_CODE_ENABLE_TELEMETRY=1
export OTEL_METRICS_EXPORTER=otlp
export OTEL_EXPORTER_OTLP_PROTOCOL=grpc
export OTEL_EXPORTER_OTLP_ENDPOINT=http://localhost:4317
```

For Prometheus, scraped from `http://localhost:9464/metrics`:

```bash theme={null}
export CLAUDE_CODE_ENABLE_TELEMETRY=1
export OTEL_METRICS_EXPORTER=prometheus
```

On a [self-hosted environment](/docs/en/self-hosted-environments-reference#pass-through-session-child-metrics), the session binds port 9464 only at the runner's default capacity of one. At higher capacity, the runner re-exposes session counters and gauges on its own `/metrics` endpoint instead.

To send metrics to multiple exporters:

```bash theme={null}
export CLAUDE_CODE_ENABLE_TELEMETRY=1
export OTEL_METRICS_EXPORTER=console,otlp
export OTEL_EXPORTER_OTLP_PROTOCOL=http/json
```

To send metrics and logs to different endpoints or backends:

```bash theme={null}
export CLAUDE_CODE_ENABLE_TELEMETRY=1
export OTEL_METRICS_EXPORTER=otlp
export OTEL_LOGS_EXPORTER=otlp
export OTEL_EXPORTER_OTLP_METRICS_PROTOCOL=http/protobuf
export OTEL_EXPORTER_OTLP_METRICS_ENDPOINT=http://metrics.example.com:4318/v1/metrics
export OTEL_EXPORTER_OTLP_LOGS_PROTOCOL=grpc
export OTEL_EXPORTER_OTLP_LOGS_ENDPOINT=http://logs.example.com:4317
```

To export metrics only, without events or logs:

```bash theme={null}
export CLAUDE_CODE_ENABLE_TELEMETRY=1
export OTEL_METRICS_EXPORTER=otlp
export OTEL_EXPORTER_OTLP_PROTOCOL=grpc
export OTEL_EXPORTER_OTLP_ENDPOINT=http://localhost:4317
```

To export events and logs only, without metrics:

```bash theme={null}
export CLAUDE_CODE_ENABLE_TELEMETRY=1
export OTEL_LOGS_EXPORTER=otlp
export OTEL_EXPORTER_OTLP_PROTOCOL=grpc
export OTEL_EXPORTER_OTLP_ENDPOINT=http://localhost:4317
```

## Telemetry from cloud sessions and Claude Tag

[Cloud sessions](/docs/en/claude-code-on-the-web), including [Claude Tag](https://claude.com/docs/claude-tag/overview) channel sessions, run in [cloud environments](/docs/en/cloud-environments) rather than on your users' devices, so a managed settings file or shell profile on those devices doesn't configure their telemetry. For sessions in Anthropic-hosted environments, this section covers where to set the telemetry variables, how to make your collector reachable from the environment, and how to tell cloud and Claude Tag sessions apart in the exported data.

To export telemetry from those sessions, set `CLAUDE_CODE_ENABLE_TELEMETRY` and the `OTEL_*` variables, using the same keys as the [administrator configuration](#administrator-configuration) example, in one of two places:

* **Server-managed settings**: add them to the `env` block of your organization's [server-managed settings](/docs/en/server-managed-settings). Claude Code fetches those settings at startup [wherever they apply](/docs/en/model-config#surface-coverage). This route doesn't configure Claude Tag sessions.
* **The environment's variables**: add them to a cloud environment's [environment variables](/docs/en/cloud-environments#set-environment-variables) to configure only the sessions that run in that environment. This is the route that reaches Claude Tag sessions.

Anyone who uses an environment can read its variables, so don't put a credential there, such as a collector token in `OTEL_EXPORTER_OTLP_HEADERS`. A [network secret](/docs/en/cloud-environments#add-network-secrets) on the environment doesn't help either, because Claude Code's own telemetry export is one of the [requests that never get the secret](/docs/en/cloud-environments#requests-that-never-get-the-credential). If your collector requires a credential, configure the whole export through server-managed settings instead, because when you set a credential there, [Claude Code removes endpoint variables set outside managed settings](#how-managed-settings-lock-the-otlp-destination).

Keep these constraints in mind when you configure telemetry for cloud sessions:

* **Let sessions reach the collector**: Claude Code sends the export through the session's network, so whether it reaches the host in your `OTEL_EXPORTER_OTLP_ENDPOINT` depends on the environment's [network access level](/docs/en/cloud-environments#access-levels). If sessions can't reach the collector's domain at the level you chose, [add the domain to the environment's allowlist](/docs/en/cloud-environments#allow-specific-domains), because no server-managed setting adds domains to an environment's network allowlist.
* **Use port 443**: serve the collector at an `https://` endpoint on port 443, because the session's network blocks ports such as 4317 and 4318.
* **Claude Tag channels**: make the allowlist and any environment-variable changes on the [shared environment](/docs/en/cloud-environments#organization-shared-environments) set as your organization's default or pinned to the channel.
* **Start a new session after you change the allowlist**: the telemetry export doesn't pick up [allowlist changes](/docs/en/cloud-environments#network-access) in a session that's already running. In a Claude Tag channel, send [`@Claude !restart`](https://claude.com/docs/claude-tag/users/commands#restart-a-stuck-or-wrong-context-session).
* **Cowork is configured separately**: Cowork sessions don't receive server-managed settings, as the [surface coverage table](/docs/en/model-config#surface-coverage) shows, so the server-managed `env` block doesn't configure their telemetry.

### Attribute telemetry to cloud sessions

By default, metrics and events from a cloud session carry the [standard attributes](#standard-attributes), including `session.id`, `ccr.session.id`, and `organization.id`, so you can filter by session or organization without extra configuration. The `ccr.session.id` value is the session's `CLAUDE_CODE_REMOTE_SESSION_ID`. To turn it into the session's transcript URL, see [Link output back to the session](/docs/en/cloud-environments#link-output-back-to-the-session).

To tell cloud sessions apart, group or filter on `ccr.session.id`, not `session.id`.

To attribute telemetry in more detail, use these options:

* **Identify Claude Tag sessions**: set `OTEL_METRICS_INCLUDE_ENTRYPOINT=true`, as described under [Metrics cardinality control](#metrics-cardinality-control). Metrics and events then carry `app.entrypoint`, whose value is `claude-in-slack` for Claude Tag sessions.
* **Add custom attributes**: set [`OTEL_RESOURCE_ATTRIBUTES`](#multi-team-organization-support) in the same place you set the other `OTEL_*` variables for those sessions. If you `export` it in the environment's [setup script](/docs/en/cloud-environments#setup-scripts) instead, the value doesn't reach Claude Code: the setup script is a separate Bash script that runs before Claude Code launches, and variables it exports end with it.

In Claude Tag channel sessions, Claude works as your organization's [shared identity](https://claude.com/docs/claude-tag/concepts/agent-identity), so the `user.*` attributes might not identify who tagged Claude.

## Available metrics and events

### Standard attributes

All metrics and events share these standard attributes:

| Attribute | Description | Controlled By |
| - | - | - |
| `session.id` | Claude Code's own session ID, which `/clear` replaces | `OTEL_METRICS_INCLUDE_SESSION_ID` (default: true) |
| `ccr.session.id` | Cloud session identifier, the value of `CLAUDE_CODE_REMOTE_SESSION_ID`, on sessions that run in a [cloud environment](/docs/en/cloud-environments) | `OTEL_METRICS_INCLUDE_SESSION_ID` (default: true) |
| `ccr.environment.id` | Environment ID, such as `ccpool_...`, on sessions that run in a [self-hosted environment](/docs/en/self-hosted-environments). Requires Claude Code v2.1.341 or later | Included when available |
| `ccr.runner.id` | ID of the [self-hosted runner](/docs/en/self-hosted-environments#runner-lifecycle) that runs the session. Requires Claude Code v2.1.341 or later | `OTEL_METRICS_INCLUDE_SESSION_ID` (default: true) |
| `app.version` | Current Claude Code version | `OTEL_METRICS_INCLUDE_VERSION` (default: false) |
| `app.entrypoint` | How the session was launched, such as `cli`, `sdk-cli`, `sdk-ts`, `sdk-py`, `claude-vscode`, `claude-desktop` for Claude Desktop Code tab sessions outside the cloud, `claude-desktop-3p` for the same sessions on a [third-party deployment](https://claude.com/docs/third-party/claude-desktop/overview), or `claude-in-slack` for Claude Tag sessions. Cloud session values include `remote`, plus `remote_desktop` and `remote_mobile` for sessions you start from Claude Desktop or the mobile app | `OTEL_METRICS_INCLUDE_ENTRYPOINT` (default: false) |
| `organization.id` | Organization UUID (when authenticated) | Always included when available |
| `user.account_uuid` | Account UUID (when authenticated) | `OTEL_METRICS_INCLUDE_ACCOUNT_UUID` (default: true) |
| `user.account_id` | Account ID in tagged format matching Anthropic admin APIs (when authenticated), such as `user_01BWBeN28...` | `OTEL_METRICS_INCLUDE_ACCOUNT_UUID` (default: true) |
| `user.id` | Outside [Claude apps gateway](/docs/en/claude-apps-gateway) sessions, a random anonymous identifier generated on first run and persisted in `~/.claude.json`. It contains no personal information and is not derived from your Claude account. Deleting the file produces a new unrelated value on next run. | No setting |
| `user.email` | User email address, from your sign-in or, in a [cloud session](/docs/en/claude-code-on-the-web), from the session's own credentials | Always included when available |
| `terminal.type` | Terminal type, such as `iTerm.app`, `vscode`, `cursor`, or `tmux` | Always included when detected |
| `client.platform` | Where a session in a [self-hosted environment](/docs/en/self-hosted-environments) was started from, such as `web_claude_ai`, `scheduled_trigger`, or `unknown`. Requires Claude Code v2.1.345 or later | Included on self-hosted sessions |
| Keys from `OTEL_RESOURCE_ATTRIBUTES` | Custom attributes you set, such as `department` or `team.id`. See [Multi-team organization support](#multi-team-organization-support) | `OTEL_METRICS_INCLUDE_RESOURCE_ATTRIBUTES` (default: true) |
| `vcs.repository.url.full`, `vcs.owner.name`, `vcs.repository.name`, `vcs.provider.name` | The session repository's identity, derived from its `origin` remote. See [Repository attributes](#repository-attributes) | `OTEL_METRICS_INCLUDE_REPOSITORY` (default: false). Requires Claude Code v2.1.269 or later |
| `anthropic.plan` | Plan, only when a session uses a claude.ai sign-in: `pro`, `max`, `team`, or `enterprise` | Included when available. Requires Claude Code v2.1.317 or later |
| `anthropic.seat_type` | Seat type, only when a session uses a claude.ai Team or Enterprise sign-in: `premium`, `standard`, `usage_based`, or `other` | Same as `anthropic.plan` |
| `anthropic.provider` | API provider, such as `firstParty` for the Anthropic API, [`bedrock`](/docs/en/amazon-bedrock), [`vertex`](/docs/en/google-vertex-ai), [`foundry`](/docs/en/microsoft-foundry), or `gateway` for a [Claude apps gateway](/docs/en/claude-apps-gateway). Sessions on a Claude apps gateway or on another [gateway](/docs/en/gateways) at `ANTHROPIC_BASE_URL` can report `firstParty` instead. To tell them from sessions on the Anthropic API, check `anthropic.custom_base_url` | Same as `anthropic.plan` |
| `anthropic.custom_base_url` | `true` when a Claude apps gateway, `ANTHROPIC_BASE_URL`, or a provider's [base URL variable](/docs/en/env-vars#variables) sends requests somewhere other than the provider's own service, otherwise `false` | Same as `anthropic.plan` |

In sessions signed in to a [Claude apps gateway](/docs/en/claude-apps-gateway) through `/login`, the CLI stamps exports with the authenticated identity: `user.id` is the IdP subject, `user.email` is the signed-in email, and `user.groups` carries IdP group membership as a comma-separated string. Each export also carries `identity.source: gateway-oidc`. The gateway identity is applied last, so `user.*` and `identity.*` keys set through `OTEL_RESOURCE_ATTRIBUTES` are ignored on those sessions.

> [!NOTE]
>
> Events that Claude Code logs before a developer signs in don't carry the gateway identity. When Claude Code opens a session signed out of the gateway, for example after [the gateway ends the sign-in](/docs/en/errors#cloud-gateway-session-expired), the startup events logged before sign-in carry the anonymous `user.id` and no `identity.source`. These include [`managed_settings_resolved`](#managed-settings-resolved-event), [`plugin_loaded`](#plugin-loaded-event), and [`mcp_server_connection`](#mcp-server-connection-event).

For the identity attributes on Claude Desktop and Cowork sessions that connect through a gateway, see the [gateway `telemetry` reference](/docs/en/claude-apps-gateway-config#telemetry).

Events additionally include the following attributes. These are never attached to metrics because they would cause unbounded cardinality:

* `prompt.id`: UUID correlating a user prompt with all subsequent events until Claude Code clears or replaces it. See [Event correlation attributes](#event-correlation-attributes).
* `workspace.host_paths`: host workspace directories selected in the desktop app, as a string array
* `workflow.run_id`: run identifier, prefixed `wf_`, on the API and tool events emitted by agents that belong to a [Workflow](/docs/en/workflows) tool run. Filtering events by one `workflow.run_id` reconstructs that run's API requests and tool results. It matches the run identifier reported in the Workflow tool result.
* `workflow.name`: name of the workflow, its script's `meta.name`, emitted alongside `workflow.run_id`. Built-in workflow names appear verbatim when the run executes the unmodified built-in script. User-authored names, including edited copies of built-in scripts, are replaced with `custom` unless `OTEL_LOG_TOOL_DETAILS=1` is set.
* `agent_id`: identifier of the [subagent](/docs/en/sub-agents) that raised the event, such as `a3f2c1b4d5e6f7a80`. Events that carry it include a subagent's API and tool events, its [`assistant_response`](#assistant-response-event) events, and [`subagent_completed`](#subagent-completed-event) for the finished subagent. Absent on main-session and [in-process teammate](/docs/en/agent-teams#choose-a-display-mode) events. The subagent's [span `agent_id`](#span-attributes) is the same value, or adds a label after the leading `a` as in `acompact-3f2c1b4d5e6f7a80`. Requires Claude Code v2.1.310 or later
* `parent_agent_id`: the `agent_id` of the agent that spawned or last resumed the subagent that raised the event. Absent when that agent is the main session. Requires Claude Code v2.1.310 or later

#### Repository attributes

Set `OTEL_METRICS_INCLUDE_REPOSITORY=true` to tag metrics and events with the identity of the session's repository, so a shared collector can attribute usage per repository. Requires Claude Code v2.1.269 or later.

The attributes flow only to your own exporters; Anthropic's telemetry excludes every `vcs.*` key.

Claude Code derives these attributes once per session from the repository's `origin` remote:

| Attribute | Value |
| - | - |
| `vcs.repository.url.full` | The repository's browser URL without `.git`, such as `https://github.com/example-org/example-repo` |
| `vcs.owner.name` | The owner or group path, such as `example-org`; omitted when the remote path has a single segment |
| `vcs.repository.name` | The bare repository name, such as `example-repo` |
| `vcs.provider.name` | `github`, `gitlab`, `bitbucket`, or `gitea` when Claude Code recognizes the remote's host or URL shape as one of those providers; omitted otherwise |

A Bitbucket Cloud remote on `ssh.bitbucket.org` produces the same values as one on `bitbucket.org`, though the hosts differ. Before v2.1.335, that remote's `vcs.repository.url.full` used the host `ssh.bitbucket.org`, and `vcs.provider.name` was omitted.

Values are lowercased, and credentials, query strings, and fragments from the remote URL never appear in them. The attributes are omitted when the session has no `origin` remote, when the remote isn't URL-shaped, or when the only enclosing repository is your home directory.

##### Override repository attributes

To replace a derived value, such as when HTTPS and SSH clones of one repository report different URLs, declare its `vcs.*` key in [`OTEL_RESOURCE_ATTRIBUTES`](#multi-team-organization-support). If you declare `vcs.repository.url.full`, Claude Code reports only the keys you declare, so add every other `vcs.*` key you want.

### Metrics

Claude Code exports the following metrics. The Unit column shows the OpenTelemetry unit string attached to each metric; count metrics carry none.

| Metric Name | Description | Unit |
| - | - | - |
| `claude_code.session.count` | Count of sessions started | none |
| `claude_code.lines_of_code.count` | Count of lines of code modified | none |
| `claude_code.pull_request.count` | Number of pull requests created | none |
| `claude_code.commit.count` | Number of git commits created | none |
| `claude_code.cost.usage` | Cost of the Claude Code session | USD |
| `claude_code.token.usage` | Number of tokens used | tokens |
| `claude_code.code_edit_tool.decision` | Count of code editing tool permission decisions | none |
| `claude_code.active_time.total` | Total active time | s |

When `prometheus` is the only exporter listed in `OTEL_METRICS_EXPORTER`, Claude Code omits the `USD`, `tokens`, and `s` units from the exported metrics so the scrape stays valid Prometheus text format. Metric names don't change, and configurations that combine exporters, such as `otlp,prometheus`, keep the units.

### Metric details

Each metric includes the [standard attributes](#standard-attributes).

#### Session counter

Incremented at the start of each session. To count active users instead, see [Usage monitoring](#usage-monitoring).

**Attributes**:

* All [standard attributes](#standard-attributes)
* `start_type`: How the session was started. One of `"fresh"`, `"resume"`, `"continue"`, or `"agents_view"`. The `"agents_view"` value identifies the `claude agents` dashboard process, a user-launched local UI rather than a conversational session. Filter on this value to separate UI process launches from conversational sessions in your dashboards.

#### Lines of code counter

Incremented when code is added or removed.

**Attributes**:

* All [standard attributes](#standard-attributes)
* `type`: (`"added"`, `"removed"`)
* `model`: Model identifier for the model that made the change (for example, "claude-sonnet-5")

#### Pull request counter

Incremented when Claude Code creates a pull request or merge request through a shell command or an MCP tool.

**Attributes**:

* All [standard attributes](#standard-attributes)

#### Commit counter

Incremented when creating git commits via Claude Code.

**Attributes**:

* All [standard attributes](#standard-attributes)

#### Cost counter

Incremented after API requests. If you use credentials such as an API key, [cloud account](/docs/en/third-party-integrations), or Enterprise `/login` sign-in, the counter includes [Claude Code's own auto mode classifier requests](/docs/en/auto-mode-classifier-billing#find-classifier-requests-in-your-usage-data) on v2.1.326 and later. In that case, your totals can step up after you upgrade.

The `agent.name`, `skill.name`, `plugin.name`, `mcp_server.name`, and `mcp_tool.name` attributes can replace a name with a `"custom"` or `"third-party"` placeholder. If you set `OTEL_LOG_TOOL_DETAILS=1`, they carry the real names instead.

**Attributes**:

* All [standard attributes](#standard-attributes)
* `model`: Model identifier (for example, "claude-sonnet-5")
* `query_source`: Category of the subsystem that issued the request. One of `"main"`, `"subagent"`, `"auxiliary"`, `"plugin_model_complete"`, or `"plugin_model_classify"`. The last two mark the requests a [mod](/docs/en/plugins/mods/overview) makes with `$.model.complete` or `$.model.classify`. Claude Code counts those requests from v2.1.324, so totals can step up after you upgrade.
* `speed`: `"fast"` when the request used fast mode. Absent otherwise
* `effort`: [Effort level](/docs/en/model-config#adjust-effort-level) applied to the request: `"low"`, `"medium"`, `"high"`, `"xhigh"`, or `"max"`. Absent when Claude Code sends no effort level, for example on a model that doesn't support effort.
* `agent.name`: Subagent type that issued the request. Built-in agent names and agents from official-marketplace plugins appear verbatim. Other user-defined agent names are replaced with `"custom"`. Absent when the request was not issued by a named subagent type.
* `skill.name`: Skill active for the request, set by the Skill tool or a `/` command, or inherited by a spawned subagent. Built-in, bundled, user-defined, and official-marketplace plugin skill names appear verbatim. Third-party plugin skill names can be replaced with `"third-party"`, as described under `plugin.name`. Absent when no skill is active.
* `plugin.name`: Owning plugin when the active skill or subagent is provided by a plugin, or the plugin whose `$.model` call made the request. Official-marketplace plugin names appear verbatim. Third-party plugin names can be replaced with `"third-party"`. Absent for other requests.
  * From v2.1.348, names of third-party plugins and their skills can appear verbatim in `plugin.name` and `skill.name` when `OTEL_LOG_TOOL_DETAILS` is unset. To hide third-party names in both attributes, set `OTEL_LOG_TOOL_DETAILS=0`.
* `marketplace.name`: Marketplace the owning plugin was installed from. Only emitted for official-marketplace plugins, even with `OTEL_LOG_TOOL_DETAILS=1` set. Absent otherwise.
* `mcp_server.name`: MCP server whose tool result this request consumed. Built-in, claude.ai-proxied, and official-registry server names appear verbatim. User-configured server names can be replaced with `"custom"`. Absent when the request consumed no MCP tool result.
  * From v2.1.312, the name of a remote server with a fixed URL that a plugin from Anthropic's official marketplace declares also appears verbatim, as `plugin_<plugin>_<server>`. That name is replaced with `"custom"` when the plugin's marketplace copy didn't come from Anthropic's registered source, such as one mounted from a seed directory in a cloud session.
* `mcp_tool.name`: MCP tool whose result this request consumed, with the same redaction as `mcp_server.name`, except that the tool name can read `"custom"` when `mcp_server.name` shows a `plugin_<plugin>_<server>` name. Absent when the request consumed no MCP tool result.

#### Token counter

Incremented for the same requests as the [cost counter](#cost-counter).

**Attributes**:

* All [standard attributes](#standard-attributes)
* `type`: (`"input"`, `"output"`, `"cacheRead"`, `"cacheCreation"`). The `"input"` type excludes tokens read from or written to the prompt cache, which are counted under `"cacheRead"` and `"cacheCreation"`. The `"cacheCreation"` type counts cache writes with the five-minute and one-hour [cache lifetimes](/docs/en/prompt-caching#cache-lifetime) together.
* `model`: Model identifier (for example, "claude-sonnet-5")
* `query_source`: Category of the subsystem that issued the request. See [Cost counter](#cost-counter) for the values.
* `speed`: `"fast"` when the request used fast mode. Absent otherwise
* `effort`: [Effort level](/docs/en/model-config#adjust-effort-level) applied to the request. See [Cost counter](#cost-counter) for details.
* `agent.name`, `skill.name`, `plugin.name`, `marketplace.name`, `mcp_server.name`, `mcp_tool.name`: Skill, plugin, agent, and MCP attribution for the request. See [Cost counter](#cost-counter) for definitions and redaction behavior.

#### Code edit tool decision counter

Incremented on Edit, Write, and NotebookEdit permission decisions, including those by a permission mode, rule, or hook. Most Edit and Write calls that a `Read` or `Edit` deny rule refuses don't increment it.

**Attributes**:

* All [standard attributes](#standard-attributes)
* `tool_name`: Tool name (`"Edit"`, `"Write"`, `"NotebookEdit"`)
* `decision`: Either `"accept"` or `"reject"`
* `source`: Where the decision came from. One of `"config"`, `"hook"`, `"user_permanent"`, `"user_temporary"`, `"user_abort"`, or `"user_reject"`. See the [Tool decision event](#tool-decision-event) for what each value means.
* `language`: Programming language of the edited file, such as `"TypeScript"`, `"Python"`, `"JavaScript"`, or `"Markdown"`. Returns `"unknown"` for unrecognized file extensions.

#### Active time counter

Tracks time while a user types a prompt in the terminal, and during CLI processing in the main conversation, such as tool execution and AI response generation.

**Attributes**:

* All [standard attributes](#standard-attributes)
* `type`: `"user"` for keyboard interactions, `"cli"` for tool execution and AI responses

### Events

Claude Code exports the following events via OpenTelemetry logs/events (when `OTEL_LOGS_EXPORTER` is configured):

#### Event correlation attributes

When a user submits a prompt, Claude Code may make multiple API calls and run several tools. The `prompt.id` attribute lets you tie all of those events back to the prompt that triggered them. More than one `user_prompt` event can carry the same `prompt.id`: an event with [`delivery.mode`](#user-prompt-event) set to `mid_turn` carries the `prompt.id` of the running [turn](/docs/en/glossary#turn).

| Attribute | Description |
| - | - |
| `prompt.id` | UUID v4 identifier linking all events produced while processing a user prompt |
| `event.sequence` | 0-based counter for ordering events, counted per Claude Code process rather than per session |
| `message.uuid` | UUID of the message as persisted in the session transcript, the `~/.claude/projects/*/*.jsonl` files. Present on `assistant_response`, on `api_response_body`, and on [`user_prompt`](#user-prompt-event) except for command dispatches, which can produce zero or many messages. On `api_response_body`, and on an `assistant_response` event [without a `tool_use_id`](#assistant-response-event), this is the response's final transcript entry, which the next turn's `parentUuid` chains from. Requires Claude Code v2.1.274 or later on `api_response_body` |
| `request_id` | Server-assigned ID of the API request, read from the `request-id` response header, such as `req_011...`. On a response with no `request-id` header, as on [Amazon Bedrock](/docs/en/amazon-bedrock), the value comes from the `x-amzn-requestid` header instead. Present on `api_request`, `api_error`, `api_refusal`, `assistant_response`, `api_response_body`, [`tool_result`](#tool-result-event), and [`tool_decision`](#tool-decision-event) when the response carries either header. The `x-amzn-requestid` source requires Claude Code v2.1.282 or later |
| `client_request_id` | Client-generated UUID sent as the `x-client-request-id` request header. Present on `api_request` and `api_error` on first-party API connections. Absent on third-party provider backends, some background requests, and retries through the non-streaming fallback. Pairs a request with its response and remains available for failures such as timeouts that didn't produce a server `request_id`. Unless the request was cancelled, the `llm_request` trace span has the final attempt's value |

To trace all activity triggered by a prompt, filter your events by a specific `prompt.id` value. This returns the user_prompt events, any api_request events, and any tool_result events that occurred while processing that prompt.

`event.sequence` starts at 0 each time a Claude Code process starts and counts up for the life of that process. It keeps counting across `/clear`, which assigns a new `session.id`. If you [resume a session without forking](/docs/en/how-claude-code-works#resume-or-fork-sessions), the session keeps its `session.id` but takes its `event.sequence` values from the process that resumed it, so within one session a later event can carry a lower value than an earlier one, or repeat one. To order a session's events, sort by `event.timestamp` and use `event.sequence` to order events that share a timestamp.

For message-level reconstruction, each event class carries a key that matches a field in the session transcript. The transcript entry format is [internal to Claude Code](/docs/en/sessions#where-transcripts-are-stored) and changes between versions, so a pipeline that joins on these fields can break on any release; treat the joins as version-specific rather than a stable contract:

* `message.uuid` on `user_prompt`, `assistant_response`, and `api_response_body`
* `request_id` on the API events, persisted as `requestId` on the transcript's assistant entries
* `tool_use_id` on `tool_result` and `tool_decision` events, on [`assistant_response`](#assistant-response-event) events for messages sent with a tool, and on `safety_event` events except those for the [end of a turn](#safety-event)

#### User prompt event

Logged when a prompt is submitted, including on turns Claude Code starts on its own.

An event with `delivery.mode` set to `mid_turn` records a prompt that Claude Code took from the queue during a [turn](/docs/en/glossary#turn), such as a [message queued while Claude runs tool calls](/docs/en/interactive-mode#when-claude-code-sends-what-you-queued). It carries that turn's [`prompt.id`](#event-correlation-attributes). If you join `user_prompt` events to other events on `prompt.id`, the result repeats that turn's rows for each `mid_turn` event: join only `user_prompt` events that have no `delivery.mode` attribute.

**Event Name**: `claude_code.user_prompt`

**Attributes**:

* All [standard attributes](#standard-attributes)
* `event.name`: `"user_prompt"`
* `event.timestamp`: ISO 8601 timestamp
* `event.sequence`: per-process counter for ordering events, described under [Event correlation attributes](#event-correlation-attributes)
* `prompt_length`: Length of the prompt
* `prompt`: Prompt content. Redacted by default. Set `OTEL_LOG_USER_PROMPTS=1` to include it
* `prompt_text`: Same value as `prompt`, redacted under the same gate. A backend that stores dotted attribute names as nested objects reads `prompt.id` as `id` inside an object named `prompt` and can lose the prompt string. Read `prompt_text` there instead. Requires Claude Code v2.1.287 or later
* `message.uuid`: UUID of the resulting user message, matching the persisted transcript entry. Absent on command dispatches, which can produce zero or many messages. On a `mid_turn` event, look for this value in the `attachment.source_uuid` of the transcript's `queued_command` attachment entries. Not every `mid_turn` event has such an entry.
* `delivery.mode`: `"mid_turn"` when Claude Code took the prompt from the queue during a turn. Not set when the prompt started a turn. Requires Claude Code v2.1.324 or later.
* `command_name`: Command name when the prompt invokes one. Built-in and bundled command names such as `compact` or `debug` are emitted as-is; aliases such as `reset` emit as typed rather than the canonical name. Custom, plugin, and MCP command names collapse to `custom` or `mcp` unless `OTEL_LOG_TOOL_DETAILS=1` is set
* `command_source`: Origin of the command when present: `builtin`, `custom`, or `mcp`. Plugin-provided commands report as `custom`

#### Assistant response event

An `assistant_response` event holds either the text of an API response or a message that Claude wrote to the user by calling a tool. The `tool_use_id` attribute tells you which:

* **Text reply, no `tool_use_id`**: logged after an API request that returns text content from the model. Only the response's text blocks are included.
* **Message sent with a tool, has `tool_use_id`**: `response` holds the message text from a successful call to `SendUserMessage` or Cowork's `mcp__cowork__send_user_message`. Claude Code logs the event before [`PostToolUse`](/docs/en/hooks#posttooluse) hooks run. Requires Claude Code v2.1.332 or later.

You receive `assistant_response` events with `tool_use_id` only while you include response text, as described under `response`.

**Event Name**: `claude_code.assistant_response`

**Attributes**:

* All [standard attributes](#standard-attributes)
* `event.name`: `"assistant_response"`
* `event.timestamp`: ISO 8601 timestamp
* `event.sequence`: per-process counter for ordering events, described under [Event correlation attributes](#event-correlation-attributes)
* `response_length`: Length of the response text in characters
* `response`: Response text, truncated at the content limit (60 KB by default). Redacted to `<REDACTED>` by default. Set `OTEL_LOG_ASSISTANT_RESPONSES=1` to include it. When `OTEL_LOG_ASSISTANT_RESPONSES` is unset, `OTEL_LOG_USER_PROMPTS` controls it instead, so set `OTEL_LOG_ASSISTANT_RESPONSES=0` to keep responses redacted while prompt logging is on
* `model`: Model identifier (for example, "claude-sonnet-5")
* `request_id`: API request ID, described under [Event correlation attributes](#event-correlation-attributes). On an event with `tool_use_id`, this is the ID of the API response that held the call. When that response also has text, both kinds of event share one `request_id`
* `tool_use_id`: Present only on an event for a message sent with a tool. Same value as on the call's [tool result event](#tool-result-event)
* `message.uuid`: UUID of a transcript entry. An API response is persisted as one transcript entry per content block. For a text reply, this is the last one, which the next turn's `parentUuid` chains from. For an event with `tool_use_id`, this is the entry that holds the tool call.
* `query_source`: Subsystem that issued the request, such as `"repl_main_thread"`, `"compact"`, or `"agent:custom"` for a user-defined subagent

#### Tool result event

Logged when a tool completes execution. Not emitted if the tool call was rejected; see the [Tool decision event](#tool-decision-event) for rejections.

**Event Name**: `claude_code.tool_result`

**Attributes**:

* All [standard attributes](#standard-attributes)
* `event.name`: `"tool_result"`
* `event.timestamp`: ISO 8601 timestamp
* `event.sequence`: per-process counter for ordering events, described under [Event correlation attributes](#event-correlation-attributes)
* `tool_name`: Name of the tool
* `tool_use_id`: Unique identifier for this tool invocation. Matches the `tool_use_id` passed to hooks, allowing correlation between OTel events and hook-captured data.
* `request_id`: the [`request_id`](#event-correlation-attributes) of the API response that contained this tool call or the [Code Mode](/docs/en/code-mode#monitor-code-mode-with-opentelemetry) code that made it. Use it to join the call to that response's API events. Absent when that response had no request ID, or when no API response contained the call or its code. Requires Claude Code v2.1.310 or later
* `success`: `"true"` or `"false"`
* `duration_ms`: Execution time in milliseconds
* `error_type`: Error category string when the tool failed, such as `"Error:ENOENT"` or `"ShellError"`
* `error` (when `OTEL_LOG_TOOL_DETAILS=1`): Full error message when the tool failed
* `decision_type`: Always `"accept"`, since this event is only emitted after the tool runs. Rejected calls don't produce a tool result
* `decision_source`: Where the permission decision came from. One of `"config"`, `"hook"`, `"user_permanent"`, or `"user_temporary"`. See the [Tool decision event](#tool-decision-event) for what each value means. The reject-only sources `"user_abort"` and `"user_reject"` never appear on this event.
* `tool_input_size_bytes`: Size of the JSON-serialized tool input in bytes
* `tool_result_size_bytes`: Size of the tool result in bytes
* `mcp_server_scope`: MCP server scope identifier (for MCP tools)
* `vcs.ref.head.revision`, `vcs.ref.head.name`, `vcs.ref.head.type` (when `OTEL_LOG_TOOL_DETAILS=1`): the commit identity of a successful `git commit` run by the Bash or PowerShell tool. `vcs.ref.head.revision` is the commit SHA, `vcs.ref.head.name` is the branch it was committed on, and `vcs.ref.head.type` is `branch`. The name and type are omitted when the commit was made on a detached HEAD. Requires Claude Code v2.1.269 or later
* `tool_parameters` (when `OTEL_LOG_TOOL_DETAILS=1`): JSON string containing tool-specific parameters. For Claude Desktop's in-process servers in [sessions it owns](#tool-decision-event), the `mcp_server_name`/`mcp_tool_name` pair is included even with the flag off. The parameters vary by tool:
  * For Bash tool: includes `bash_command`, `full_command`, `timeout`, `description`, and `dangerouslyDisableSandbox`, plus `git_commit_id` and `git_branch` when a `git commit` command succeeds. `git_commit_id` is the full commit SHA when the commit is the HEAD of the session's working directory, and git's abbreviated SHA otherwise. `git_branch` is the branch it was committed on, omitted on a detached HEAD
  * For the desktop app's workspace Bash tool, which also reports `tool_name` as `Bash`: includes only `bash_command`, `full_command`, and `timeout`
  * For MCP tools: includes `mcp_server_name`, `mcp_tool_name`
  * For Skill tool: includes `skill_name`
  * For Agent tool or legacy Task tool: includes `subagent_type`
* `tool_input` (when `OTEL_LOG_TOOL_DETAILS=1`): JSON-serialized tool arguments, including for MCP tools. Values over 512 characters, deep nesting, and large collections are truncated, and the full payload is bounded to \~4 K characters. On v2.1.332 or later, the `message` argument of `SendUserMessage` and Cowork's `mcp__cowork__send_user_message` shows as `<N chars; not recorded>` unless you [include response text](#assistant-response-event).

#### API request event

Logged for API responses.

**Event Name**: `claude_code.api_request`

**Attributes**:

* All [standard attributes](#standard-attributes)
* `event.name`: `"api_request"`
* `event.timestamp`: ISO 8601 timestamp
* `event.sequence`: per-process counter for ordering events, described under [Event correlation attributes](#event-correlation-attributes)
* `model`: Model used (for example, "claude-sonnet-5")
* `cost_usd`: Estimated cost in USD
* `cost_usd_micros`: Estimated cost in millionths of a US dollar, emitted as an integer
* `duration_ms`: Request duration in milliseconds
* `ttft_ms`: Milliseconds from the start of the request until the first event of the API's response stream arrives. The name stands for time to first token, but that stream event comes before the first token. Requires Claude Code v2.1.268 or later
* `input_tokens`: Number of input tokens, excluding tokens read from or written to the prompt cache
* `output_tokens`: Number of output tokens
* `cache_read_tokens`: Number of tokens read from cache
* `cache_creation_tokens`: Number of tokens used for cache creation
* `cache_creation_5m_tokens`, `cache_creation_1h_tokens`: the number of tokens the API response reports as written to the cache with a five-minute [cache lifetime](/docs/en/prompt-caching#cache-lifetime) and the number written with a one-hour lifetime. Both are `0` when the API response doesn't report them, even when `cache_creation_tokens` is above zero. Requires Claude Code v2.1.300 or later
* `request_id`: API request ID, such as `"req_011..."`, described under [Event correlation attributes](#event-correlation-attributes).
* `client_request_id`: Client-generated UUID sent as the `x-client-request-id` request header; see the [event correlation attributes](#event-correlation-attributes) table for when it's present
* `request_status`: `"cancelled"` if Claude Code stopped reading the response, `"failed"` if the response stream broke, otherwise absent. With either value, `output_tokens` can be an estimate. Requires Claude Code v2.1.349 or later
* `speed`: `"fast"` or `"normal"`, indicating whether fast mode was active
* `query_source`: Subsystem that issued the request, such as `"repl_main_thread"`, `"compact"`, or `"agent:custom"` for a user-defined subagent
* `effort`: [Effort level](/docs/en/model-config#adjust-effort-level) applied to the request: `"low"`, `"medium"`, `"high"`, `"xhigh"`, or `"max"`. Absent when Claude Code sends no effort level, for example on a model that doesn't support effort.
* `agent.name`, `skill.name`, `plugin.name`, `marketplace.name`, `mcp_server.name`, `mcp_tool.name`: Skill, plugin, agent, and MCP attribution for the request. See [Cost counter](#cost-counter) for definitions and redaction behavior. When a [mod](/docs/en/plugins/mods/overview) from outside the official marketplace and built-in bundle calls [`$.model`](/docs/en/plugins/mods/api#call-a-model), `marketplace.name` is also present, redacted to `"third-party"` unless you set `OTEL_LOG_TOOL_DETAILS=1`.

#### API error event

Logged when an API request to Claude fails.

**Event Name**: `claude_code.api_error`

**Attributes**:

* All [standard attributes](#standard-attributes)
* `event.name`: `"api_error"`
* `event.timestamp`: ISO 8601 timestamp
* `event.sequence`: per-process counter for ordering events, described under [Event correlation attributes](#event-correlation-attributes)
* `model`: Model used (for example, "claude-sonnet-5")
* `error`: Error message
* `status_code`: HTTP status code as a number. Absent for non-HTTP errors such as connection failures.
* `duration_ms`: Request duration in milliseconds
* `attempt`: Number of attempts made, including the initial request. [Detect retry exhaustion](#detect-retry-exhaustion) says when the count starts again
* `request_id`: API request ID, such as `"req_011..."`, described under [Event correlation attributes](#event-correlation-attributes).
* `client_request_id`: Client-generated UUID sent as the `x-client-request-id` request header. Available even when a failure such as a timeout or connection error never produced a server `request_id`; see the [event correlation attributes](#event-correlation-attributes) table for when it's present.
* `speed`: `"fast"` or `"normal"`, indicating whether fast mode was active
* `query_source`: Subsystem that issued the request, such as `"repl_main_thread"`, `"compact"`, or `"agent:custom"` for a user-defined subagent
* `effort`: [Effort level](/docs/en/model-config#adjust-effort-level) applied to the request. Absent when Claude Code sends no effort level, for example on a model that doesn't support effort.
* `agent.name`, `skill.name`, `plugin.name`, `marketplace.name`, `mcp_server.name`, `mcp_tool.name`: Skill, plugin, agent, and MCP attribution for the request. See [Cost counter](#cost-counter) for definitions and redaction behavior. For `marketplace.name` on a mod's `$.model` calls, see [`api_request`](#api-request-event).

#### API refusal event

Logged when an API request returns `stop_reason: "refusal"`. Refusals arrive on a successful response stream rather than as an HTTP error, so the `api_error` event doesn't fire for them.

**Event Name**: `claude_code.api_refusal`

**Attributes**:

* All [standard attributes](#standard-attributes)
* `event.name`: `"api_refusal"`
* `event.timestamp`: ISO 8601 timestamp
* `event.sequence`: per-process counter for ordering events, described under [Event correlation attributes](#event-correlation-attributes)
* `model`: Model identifier from the request
* `request_id`: API request ID, such as `"req_011..."`, described under [Event correlation attributes](#event-correlation-attributes).
* `query_source`: Subsystem that issued the request, such as `"repl_main_thread"`, `"compact"`, or `"agent:custom"` for a user-defined subagent
* `speed`: Either `"fast"` when [Fast mode](/docs/en/fast-mode) is active, or `"normal"`
* `attempt`: Retry attempt number. The first attempt is `1`.
* `effort`: [Effort level](/docs/en/model-config#adjust-effort-level) applied to the request. Absent when Claude Code sends no effort level, for example on a model that doesn't support effort.
* `server_fallback_hop`: `true` when the API's server-side model fallback already retried this refusal on a different model, so the user did not see this particular refusal. `false` when the request ended in a refusal. A single turn can emit both a `true` hop event and a later `false` final event when the fallback model also refuses.
* `has_category`: `true` when the refusal came with one of the values listed for the `category` attribute, otherwise `false`. Before v2.1.341, absent when `server_fallback_hop` is `true`.
* `has_explanation`: `true` when the API response carried a `stop_details.explanation`, otherwise `false`. Absent when `server_fallback_hop` is `true`.
* `category`: The refusal category from the API response. One of `"cyber"`, `"bio"`, `"frontier_llm"`, `"reasoning_extraction"`, or `"general_harms"`. Only present when `has_category` is `true`. Some sessions send it only when you set [`OTEL_LOG_TOOL_DETAILS=1`](/docs/en/env-vars#variables). Before v2.1.341, every session requires that variable. The `"general_harms"` value requires Claude Code v2.1.341 or later.
* `agent.name`, `skill.name`, `plugin.name`, `marketplace.name`, `mcp_server.name`, `mcp_tool.name`: Skill, plugin, agent, and MCP attribution for the request. See [Cost counter](#cost-counter) for definitions and redaction behavior.

#### API request body event

Logged for API request attempts when `OTEL_LOG_RAW_API_BODIES` is set.

**Event Name**: `claude_code.api_request_body`

**Attributes**:

* All [standard attributes](#standard-attributes)
* `event.name`: `"api_request_body"`
* `event.timestamp`: ISO 8601 timestamp
* `event.sequence`: per-process counter for ordering events, described under [Event correlation attributes](#event-correlation-attributes)
* `body`: JSON-serialized Messages API request parameters, such as the system prompt, messages, and tools, truncated at the content limit (60 KB by default). Extended-thinking content in prior assistant turns is redacted. Emitted only in inline mode (`OTEL_LOG_RAW_API_BODIES=1`).
* `body_ref`: Absolute path to a `<dir>/<uuid>.request.json` file containing the untruncated body. Emitted only in file mode (`OTEL_LOG_RAW_API_BODIES=file:<dir>`).
* `body_length`: Untruncated body length. UTF-8 bytes when `OTEL_LOG_RAW_API_BODIES=file:<dir>`, or UTF-16 code units when `=1`
* `body_truncated`: `"true"` when inline truncation occurred. Absent in file mode and when no truncation occurred.
* `model`: Model identifier from the request parameters
* `query_source`: Subsystem that issued the request (for example, `"compact"`)
* `request_body_id`: UUID that identifies this attempt's request body. The [`api_response_body` event](#api-response-body-event) for the attempt that succeeds carries the same value, so you can pair a response with the exact request that produced it. Requires Claude Code v2.1.274 or later

#### API response body event

Logged for successful API responses when `OTEL_LOG_RAW_API_BODIES` is set.

To find the request and response files behind a transcript message, set `OTEL_LOG_RAW_API_BODIES=file:<dir>` and read `<dir>/index.jsonl`. The index file requires Claude Code v2.1.274 or later.

Claude Code appends one JSON line to that file for each response it logs, with these fields:

* `timestamp`
* `session_id`
* `query_source`
* `model`
* `request_id`
* `message_id`
* `message_uuid`
* `request_file`
* `response_file`

**Event Name**: `claude_code.api_response_body`

**Attributes**:

* All [standard attributes](#standard-attributes)
* `event.name`: `"api_response_body"`
* `event.timestamp`: ISO 8601 timestamp
* `event.sequence`: per-process counter for ordering events, described under [Event correlation attributes](#event-correlation-attributes)
* `body`: JSON-serialized Messages API response, including the id, content blocks, usage, and stop reason, truncated at the content limit (60 KB by default). Extended-thinking content is redacted. Emitted only in inline mode (`OTEL_LOG_RAW_API_BODIES=1`).
* `body_ref`: Absolute path to a `<dir>/<request_id>.response.json` file containing the untruncated body. Emitted only in file mode (`OTEL_LOG_RAW_API_BODIES=file:<dir>`).
* `body_length`: Untruncated body length. UTF-8 bytes when `OTEL_LOG_RAW_API_BODIES=file:<dir>`, or UTF-16 code units when `=1`
* `body_truncated`: `"true"` when inline truncation occurred. Absent in file mode and when no truncation occurred.
* `model`: Model identifier
* `query_source`: Subsystem that issued the request
* `request_id`: API request ID, such as `"req_011..."`, described under [Event correlation attributes](#event-correlation-attributes).
* `request_body_id`: The `request_body_id` of the [`api_request_body` event](#api-request-body-event) that this response answers. Requires Claude Code v2.1.274 or later
* `message.id`: Message ID the API assigned to the response, the `id` field of the response body. Requires Claude Code v2.1.274 or later
* `message.uuid`: UUID of the response's final transcript entry. Together with `request_body_id`, it links a transcript message to the request and response bodies behind it. Requires Claude Code v2.1.274 or later

#### Tool decision event

Logged when a tool permission decision is made (accept/reject). Most Read, Write, and Edit calls that a `Read` or `Edit` deny rule refuses are still refused but don't send it.

**Event Name**: `claude_code.tool_decision`

**Attributes**:

* All [standard attributes](#standard-attributes)
* `event.name`: `"tool_decision"`
* `event.timestamp`: ISO 8601 timestamp
* `event.sequence`: per-process counter for ordering events, described under [Event correlation attributes](#event-correlation-attributes)
* `tool_name`: Name of the tool (for example, "Read", "Edit", "Write", "NotebookEdit")
* `tool_use_id`: Unique identifier for this tool invocation. Matches the `tool_use_id` passed to hooks, allowing correlation between OTel events and hook-captured data.
* `request_id`: the [`request_id`](#event-correlation-attributes) of the API response that contained this tool call or the [Code Mode](/docs/en/code-mode#monitor-code-mode-with-opentelemetry) code that made it. Use it to join the call to that response's API events. Absent when that response had no request ID, or when no API response contained the call or its code. Requires Claude Code v2.1.310 or later
* `decision`: Either `"accept"` or `"reject"`
* `tool_source`: Always present. The tool's provenance, as a closed set of CLI-authored values:
  * `"builtin"`: the CLI's own tools
  * `"mcp"`: MCP servers generally
  * `"sdk_host_builtin_mcp"`: a server that Claude Desktop provides in-process, including connectors and servers a user added in the app, in a session Claude Desktop owns. Claude Desktop owns a session it started from one of its own entrypoints, `claude-desktop`, `claude-desktop-3p`, or `local-agent`, when that session isn't a nested child. Nested sessions, including sessions Claude Code itself spawns, report these servers as `"mcp"`
* `source`: Where the decision came from:

  * `"config"`: Decided automatically without prompting, by one of these sources:

    * Project settings
    * Allow or deny rules in the user's personal settings
    * Enterprise managed policy
    * `--allowedTools` or `--disallowedTools` flags
    * The active permission mode
    * The auto mode classifier, whose verdict the same event records in `classifier_verdict`
    * A grant for the rest of the session, given at an earlier permission prompt in the same interactive CLI session
    * The tool being inherently safe
    * An Agent SDK [`canUseTool`](/docs/en/agent-sdk/typescript#canusetool) callback or [`--permission-prompt-tool`](/docs/en/cli-reference#cli-flags) tool that answers with [`decisionClassification: "config"`](/docs/en/agent-sdk/typescript#permissionresult). Requires Claude Code v2.1.336 or later

    The `source` value doesn't indicate which of these sources matched. No `tool_decision` attribute names the permission rule or setting that refused the call.

    Claude Code also reports `"config"` when the permission prompt request itself fails. For example, that request fails when the Agent SDK's [`canUseTool`](/docs/en/agent-sdk/typescript#canusetool) callback or the [`--permission-prompt-tool`](/docs/en/cli-reference#cli-flags) tool returns an invalid result, or when the input stream closes while the request is pending.
  * `"hook"`: A `PreToolUse` or `PermissionRequest` hook returned the decision.
  * `"user_permanent"`: Emitted when the user chose a "Yes, and don't ask again" option at a permission prompt, which saves an allow rule to their [personal settings](/docs/en/settings#settings-precedence). Treated as an accept.
  * `"user_temporary"`: Emitted when the user chose "Yes" at a permission prompt for a one-time approval. Also emitted for an option that grants access for the rest of the session on a file edit or read prompt. Treated as an accept.
  * `"user_abort"`: Emitted when the user dismissed a permission prompt without answering, such as by pressing the `Esc` key at an MCP tool or WebFetch prompt. In Agent SDK and non-interactive `-p` sessions, this includes interrupting the turn while a `canUseTool` or `--permission-prompt-tool` permission request is pending. Treated as a reject.
  * `"user_reject"`: Emitted when the user chose "No" when prompted, or pressed the `Esc` key at a Bash, PowerShell, or file permission prompt in the interactive CLI. Treated as a reject.

  In Agent SDK and non-interactive `-p` sessions, a call that matches a saved rule or session grant can emit one of these values instead of `"config"`:

  * `"user_permanent"`: an allow rule in personal settings
  * `"user_temporary"`: a session grant
  * `"user_reject"`: a deny rule in personal settings
* `classifier_verdict`: The auto mode [classifier](/docs/en/permission-modes#how-the-classifier-evaluates-actions) verdict for the call, or why Claude Code denied the call when none came. Requires Claude Code v2.1.301 or later

  * `"allow"`: the classifier approved the call
  * `"block"`: the classifier blocked the call. A classifier check that fails partway through can also end as `"block"`, so a partial classifier outage can appear as more blocks rather than as `"unavailable"`
  * `"no_verdict"`: the check ran but gave [no usable verdict](/docs/en/errors#auto-mode-cannot-determine-the-safety-of-an-action), so Claude Code denied the call. The denial doesn't mean the classifier found the call unsafe
  * `"unavailable"`: the request to the classifier failed, for example on a rate limit, timeout, or connection error, so Claude Code denied the call. With [server-side classifier review](/docs/en/permission-modes#server-side-classifier-review), it also marks a call denied because [the server returned no safety verdict](/docs/en/errors#the-server-returned-no-safety-verdict)

  The attribute also appears on plan mode calls when [the classifier reviews commands in plan mode](/docs/en/permission-modes#analyze-before-you-edit-with-plan-mode). The attribute is absent in these cases:

  * An allow or deny [permission rule](/docs/en/permissions#manage-permissions) decided the call
  * Claude Code approved the call in auto mode without asking the classifier
  * In [Code Mode](/docs/en/code-mode#monitor-code-mode-with-opentelemetry), the classifier's review of the code covered the call
  * The user answered the prompt Claude Code showed after [repeated blocks](/docs/en/permission-modes#repeated-block-thresholds)
  * In a `-p` run without `--permission-prompt-tool`, Claude Code denied the call after repeated blocks because there was nobody to answer a prompt. That event reports `decision` as `"reject"` and `source` as `"config"`
* `classifier_category` (when `OTEL_LOG_TOOL_DETAILS=1`): The name of the [policy](/docs/en/auto-mode-config#fix-a-policy-denial) or [built-in rule](/docs/en/auto-mode-config#inspect-the-defaults-and-your-effective-config) the classifier named when it blocked the call, in lowercase with underscores, such as `"data_exfiltration"` for the Data Exfiltration rule. Requires Claude Code v2.1.301 or later. The attribute is present when both of these hold:

  * `classifier_verdict` is `"block"`
  * The classifier gave exactly one name, and Claude Code recognizes it as a policy or a built-in rule

  Before v2.1.302, the attribute was also absent on any block that [server-side classifier review](/docs/en/permission-modes#server-side-classifier-review) decided. Before v2.1.323, it was absent on blocks that named a policy.
* `permission_mode`: [Permission mode](/docs/en/permission-modes) active when this call's permission check began: `"default"`, `"plan"`, `"acceptEdits"`, `"bypassPermissions"`, `"dontAsk"`, or `"auto"`. Manual mode appears as `"default"`. A [subagent](/docs/en/sub-agents#permission-modes) call reports the subagent's permission mode rather than the session's. Requires Claude Code v2.1.301 or later
* `tool_parameters` (when `OTEL_LOG_TOOL_DETAILS=1`): JSON string containing tool-specific parameters. Same shape as the [Tool result event](#tool-result-event), minus post-execution fields such as `git_commit_id`. Values may differ from `tool_result` for an accepted call if the permission decision rewrites the tool input via `updatedInput`. Use this attribute to see which command was rejected when `decision` is `"reject"`.
  * For `"sdk_host_builtin_mcp"` tools: `mcp_server_name` and `mcp_tool_name` are included even with the `OTEL_LOG_TOOL_DETAILS` variable off. For user-configured servers reported as `"mcp"`, the event's `tool_name` is the literal `"mcp_tool"`.
  * For Bash tool: includes `bash_command`, `full_command`, `timeout`, `description`, `dangerouslyDisableSandbox`. The desktop app's workspace bash tool also reports `tool_name` as `Bash`, but includes only `bash_command`, `full_command`, and `timeout`
  * For MCP tools: includes `mcp_server_name`, `mcp_tool_name`
  * For Skill tool: includes `skill_name`
  * For Agent tool or legacy Task tool: includes `subagent_type`

If you lower the OpenTelemetry SDK's `OTEL_LOGRECORD_ATTRIBUTE_COUNT_LIMIT` below the number of attributes on a `tool_decision` event, the SDK drops the attributes that Claude Code set last. The SDK drops these before any other attribute, in this order, skipping any the event doesn't carry:

1. `parent_agent_id`
2. `agent_id`
3. `request_id`
4. `permission_mode`
5. `classifier_category`
6. `classifier_verdict`

`permission_mode`, `classifier_category`, and `classifier_verdict` drop in this order on Claude Code v2.1.302 or later. `parent_agent_id`, `agent_id`, and `request_id` require v2.1.310 or later.

#### Safety event

Claude Code has stopped sending `claude_code.safety_event`:

* **v2.1.312 and later**: these versions don't send the event, and no setting turns it on
* **v2.1.307 through v2.1.311**: a session stops sending the event at its next feature-flag refresh. A session that doesn't [fetch feature flags](/docs/en/env-vars#features-that-need-feature-flag-fetching), such as on Amazon Bedrock, Google Cloud's Agent Platform, or Microsoft Foundry, can keep sending it.

For refused tool calls, use the [Tool decision event](#tool-decision-event).

The event details here describe events from v2.1.307 through v2.1.311, where a safety event records [cases](#safety-event-categories) such as these:

* A check refuses a tool call or requires a permission prompt, except for [calls without a safety event](#calls-without-a-safety-event)
* The [sandbox's network proxy](/docs/en/sandbox-reference#sandbox-network-proxy) refuses a connection or request
* A hook blocks a result or the end of a turn

The event exports with the other events and has no separate setting. The event's own attributes hold no command text, file paths, host names, or MCP server and tool names. The record also carries the [standard attributes](#standard-attributes) every event has, which can include `workspace.host_paths` and the [repository attributes](#repository-attributes). To see the command or MCP tool behind an event, set `OTEL_LOG_TOOL_DETAILS=1` and read `tool_parameters` on the matching `tool_decision` event.

**Event Name**: `claude_code.safety_event`

**Attributes**:

* All [standard attributes](#standard-attributes)
* `event.name`: `"safety_event"`
* `event.timestamp`: ISO 8601 timestamp
* `event.sequence`: per-process counter for ordering events, described under [Event correlation attributes](#event-correlation-attributes)
* `category`: The check or outcome, a [category value](#safety-event-categories)
* `decision`: `"accept"`, `"reject"`, or `"sent_back"` when a hook blocked a result or turn end
* `decision_source`: Who or what decided, a [`tool_decision`](#tool-decision-event) `source` value or `"other"`
* `reason_code`: The check's reason, such as `"rule:policySettings"`, `"mode:dontAsk"`, `"hook:PreToolUse"`, `"classifier:auto-mode"`, `"bashMiss:too-complex"`, or `"unknown"`
* `reason_type`: The check's reason type, such as `"rule"`, `"subcommandResults"`, `"mode"`, `"hook"`, `"classifier"`, or `"asyncAgent"`
* `rule_source`: Settings source of the rule involved, such as `"policySettings"`, `"userSettings"`, `"projectSettings"`, `"localSettings"`, `"flagSettings"`, `"cliArg"`, or `"session"`
* `grant_scope`: `"once"` or `"session"` for a prompt approved without saving a rule to a settings file
* `circuit_breaker`: The built-in safety check, such as `"dangerousRemoval"`, `"outsideReadsBlocked"`, or `"claudeSettingsFile"`
* `classifier_category`: With `OTEL_LOG_TOOL_DETAILS=1`, the [built-in rule](/docs/en/auto-mode-config#inspect-the-defaults-and-your-effective-config) behind an auto mode block, such as `"data_exfiltration"`, under the same conditions as on [`tool_decision`](#tool-decision-event)
* `hook_event`: `"pre_tool_use"` for a `PreToolUse` hook, or `"post_tool_use"`, `"post_tool_use_failure"`, `"stop"`, or `"subagent_stop"` on `"hook_review"` events
* `tool_class`: `"bash"` for Bash and [Monitor](/docs/en/tools-reference#monitor-tool), `"powershell"`, `"file"` for Read, Edit, Write, NotebookEdit, Glob, and Grep, `"web"` for WebFetch and WebSearch, `"mcp"`, or `"other"`
* `tool_name`: The tool's name, such as `"Bash"` for a built-in tool, or `"mcp_tool"`, `"skill_tool"`, `"dynamic_tool"`, or `"other_tool"`
* `tool_source`: `"builtin"`, `"mcp"`, or `"sdk_host_builtin_mcp"`, as on [`tool_decision`](#tool-decision-event)
* `permission_mode`: The call's [permission mode](/docs/en/permission-modes) when checked: `"default"`, `"plan"`, `"acceptEdits"`, `"bypassPermissions"`, `"dontAsk"`, or `"auto"`
* `tool_use_id`: The call's ID, as on `tool_decision` and `tool_result`
* `sandbox_violation_count`: How many distinct connections or requests from the call's command the sandbox's network proxy refused, `"0"` to `"20"` as a string. Refusals are counted for a sandboxed command that finished in the foreground
* `sandbox_enabled`: `"true"` if [sandboxing](/docs/en/sandboxing) is on for the session, else `"false"`

These are the event's own attributes when a managed-settings deny rule refuses a Bash command:

```json theme={null}
{
  "event.name": "safety_event",
  "category": "managed_policy",
  "decision": "reject",
  "decision_source": "config",
  "reason_code": "rule:policySettings",
  "rule_source": "policySettings",
  "tool_class": "bash",
  "tool_name": "Bash",
  "tool_source": "builtin",
  "permission_mode": "default",
  "tool_use_id": "toolu_01ABC123...",
  "sandbox_violation_count": "0",
  "sandbox_enabled": "false"
}
```

##### Safety event categories

| Value | Check or outcome | Detail attribute |
| - | - | - |
| `"permission_rule"` | A deny or ask [permission rule](/docs/en/permissions#manage-permissions) outside managed settings | `rule_source` |
| `"managed_policy"` | A deny or ask rule from [managed settings](/docs/en/permissions#managed-settings) | `rule_source` |
| `"permission_mode"` | [`dontAsk`](/docs/en/permission-modes#allow-only-pre-approved-tools-with-dontask-mode) or [plan](/docs/en/permission-modes#analyze-before-you-edit-with-plan-mode) mode, or a prompt with [no category](#prompts-with-no-category) in a session that can't show prompts, as with [`--permission-prompts none`](/docs/en/headless#turn-off-permission-prompts-in-unattended-runs) | `reason_code`, `reason_type` |
| `"hook"` | A hook, such as [`PreToolUse`](/docs/en/hooks#pretooluse) or [`PermissionRequest`](/docs/en/hooks#permissionrequest) | `hook_event`, `reason_code` |
| `"auto_mode_block"` | The auto mode [classifier](/docs/en/permission-modes#how-the-classifier-evaluates-actions) blocked the call | `classifier_category` |
| `"auto_mode_no_verdict"` | No usable [classifier verdict](/docs/en/errors#auto-mode-cannot-determine-the-safety-of-an-action), such as after a failed request | `reason_code` |
| `"safety_check"` | A built-in safety check, such as for Read, Edit, or Write outside your [working directories](/docs/en/permissions#working-directories) | `circuit_breaker` |
| `"static_analysis"` | How a Bash or Monitor command is written, such as one too complex to analyze | `reason_code` |
| `"sandbox_override"` | The prompt to [run a command outside the sandbox](/docs/en/sandbox-setup#the-unsandboxed-retry-escape-hatch) | `reason_code` |
| `"user_rejected"` | Someone declined or dismissed a prompt that had [no category](#prompts-with-no-category) or that only a hook required, or a `canUseTool` callback or `--permission-prompt-tool` tool denied one | `decision_source` |
| `"sandbox_network"` | The call ran and the [sandbox's network proxy](/docs/en/sandbox-reference#sandbox-network-proxy) refused a connection or request | `sandbox_violation_count` |
| `"sandbox_other"` | Like `"sandbox_network"`, but no refused target reads as a host name or IP address | `sandbox_violation_count` |
| `"hook_review"` | A hook [blocked the call's result](/docs/en/hooks#posttooluse-decision-control) or [the end of a turn](/docs/en/hooks#stop-decision-control) | `hook_event` |
| `"other"` | A refusal no other value describes | `reason_code` |

To find proxy refusals under any `category`, filter for a `sandbox_violation_count` that is present and isn't `"0"`.

##### Calls without a safety event

To find calls refused because nobody could answer a [prompt with no category](#prompts-with-no-category), look for [`tool_decision`](#tool-decision-event) events reporting `"reject"` with `source` `"config"` and no safety event sharing their `tool_use_id`. Such refusals happen in a `-p` run with neither [`--permission-prompt-tool`](/docs/en/cli-reference#cli-flags) nor `--permission-prompts none`.

Check calls such as these for a `tool_decision` event, since they have no safety event except [`"sandbox_network"`, `"sandbox_other"`, or `"hook_review"` events](#safety-event-categories) sent after they run:

* A call approved at a prompt with no category
* A call that a `canUseTool` callback or `--permission-prompt-tool` tool approved at a prompt only a `PreToolUse` hook required
* An [`AskUserQuestion`](/docs/en/tools-reference#askuserquestion-tool-behavior) or `ExitPlanMode` call, declined or not

##### Prompts with no category

A prompt has no category when no [`category` value](#safety-event-categories) names its check, such as the `default` mode prompt for an edit inside your working directory.

#### Permission mode changed event

Logged for some permission mode changes, such as `Shift+Tab` cycling, an SDK `setPermissionMode()` call, approving a plan in the terminal, or leaving auto mode because it's no longer available.

To group tool calls by the permission mode each was checked in, use `permission_mode` on the [Tool decision event](#tool-decision-event).

**Event Name**: `claude_code.permission_mode_changed`

**Attributes**:

* All [standard attributes](#standard-attributes)
* `event.name`: `"permission_mode_changed"`
* `event.timestamp`: ISO 8601 timestamp
* `event.sequence`: per-process counter for ordering events, described under [Event correlation attributes](#event-correlation-attributes)
* `from_mode`: The previous permission mode, for example `"default"`, `"plan"`, `"acceptEdits"`, `"auto"`, or `"bypassPermissions"`
* `to_mode`: The new permission mode
* `trigger`: What caused the change, for example `"shift_tab"`, `"exit_plan_mode"`, or `"auto_gate_denied"`. Absent for some changes, such as when the SDK sets the permission mode through [`setPermissionMode()`](/docs/en/agent-sdk/typescript#query-object)

#### Auth event

Logged when `/login` or `/logout` completes.

**Event Name**: `claude_code.auth`

**Attributes**:

* All [standard attributes](#standard-attributes)
* `event.name`: `"auth"`
* `event.timestamp`: ISO 8601 timestamp
* `event.sequence`: per-process counter for ordering events, described under [Event correlation attributes](#event-correlation-attributes)
* `action`: `"login"` or `"logout"`
* `success`: `"true"` or `"false"`
* `auth_method`: Authentication method, such as `"oauth"`
* `error_category`: Categorical error kind when the action failed. The raw error message is never included
* `status_code`: HTTP status code as a string when the action failed with an HTTP error

#### MCP server connection event

Logged when an MCP server connects, disconnects, or fails to connect.

**Event Name**: `claude_code.mcp_server_connection`

**Attributes**:

* All [standard attributes](#standard-attributes)
* `event.name`: `"mcp_server_connection"`
* `event.timestamp`: ISO 8601 timestamp
* `event.sequence`: per-process counter for ordering events, described under [Event correlation attributes](#event-correlation-attributes)
* `status`: `"connected"`, `"failed"`, or `"disconnected"`
* `transport_type`: Server transport, such as `"stdio"`, `"sse"`, or `"http"`
* `server_scope`: Scope the server is configured at, such as `"user"`, `"project"`, or `"local"`
* `duration_ms`: Connection attempt duration in milliseconds
* `error_code`: Error code when the connection failed
* `is_plugin`: `true` when the server is provided by a plugin, `false` otherwise
* `plugin_id_hash` (when `is_plugin` is `true`): Stable hash of the plugin name and marketplace, for grouping events by plugin without exposing the name. Claude Code computes it as described under the [plugin loaded event](#plugin-loaded-event)
* `plugin.name` (when `is_plugin` is `true`): Name of the plugin that provides the server. For third-party plugins this is the literal string `"third-party"` unless `OTEL_LOG_TOOL_DETAILS=1`. Plugins from official Anthropic marketplaces and the built-in bundle are identified by name. The `plugin_id_hash` and `plugin.name` attributes flow to your own monitoring backend and are not sent to Anthropic
* `server_name` (when `OTEL_LOG_TOOL_DETAILS=1`): Configured server name
* `error` (when `OTEL_LOG_TOOL_DETAILS=1`): Full error message when the connection failed

#### Internal error event

Logged when Claude Code catches an unexpected internal error. Only the error class name and an errno-style code are recorded. The error message and stack trace are never included. This event is not emitted when running against Amazon Bedrock, Google Cloud's Agent Platform, or Microsoft Foundry, or when `DISABLE_ERROR_REPORTING` is set.

**Event Name**: `claude_code.internal_error`

**Attributes**:

* All [standard attributes](#standard-attributes)
* `event.name`: `"internal_error"`
* `event.timestamp`: ISO 8601 timestamp
* `event.sequence`: per-process counter for ordering events, described under [Event correlation attributes](#event-correlation-attributes)
* `error_name`: Error class name, such as `"TypeError"` or `"SyntaxError"`
* `error_code`: Node.js errno code such as `"ENOENT"` when present on the error

#### Plugin installed event

Logged when a plugin finishes installing, such as from the `/plugin` command.

**Event Name**: `claude_code.plugin_installed`

**Attributes**:

* All [standard attributes](#standard-attributes)
* `event.name`: `"plugin_installed"`
* `event.timestamp`: ISO 8601 timestamp
* `event.sequence`: per-process counter for ordering events, described under [Event correlation attributes](#event-correlation-attributes)
* `marketplace.is_official`: `"true"` if the marketplace is an official Anthropic marketplace, `"false"` otherwise
* `install.trigger`: `"cli"` or `"ui"`
* `plugin.name`: Name of the installed plugin. For third-party marketplaces this is included only when `OTEL_LOG_TOOL_DETAILS=1`
* `plugin.version`: Plugin version when declared in the marketplace entry. For third-party marketplaces this is included only when `OTEL_LOG_TOOL_DETAILS=1`
* `marketplace.name`: Marketplace the plugin was installed from. For third-party marketplaces this is included only when `OTEL_LOG_TOOL_DETAILS=1`

#### Plugin loaded event

Logged once per enabled plugin at session start. Use this event to inventory which plugins are active across your fleet, as a complement to `plugin_installed` which records the install action itself.

**Event Name**: `claude_code.plugin_loaded`

**Attributes**:

* All [standard attributes](#standard-attributes)
* `event.name`: `"plugin_loaded"`
* `event.timestamp`: ISO 8601 timestamp
* `event.sequence`: per-process counter for ordering events, described under [Event correlation attributes](#event-correlation-attributes)
* `plugin.name`: name of the plugin. For plugins outside the official marketplace and built-in bundle the value is `"third-party"` unless `OTEL_LOG_TOOL_DETAILS=1`
* `marketplace.name`: marketplace the plugin was installed from, when known. Redacted to `"third-party"` under the same condition as `plugin.name`
* `plugin.version`: version from the plugin manifest. Included only when the name is not redacted and the manifest declares a version
* `plugin.scope`: provenance category for the plugin: `"official"`, `"community"`, `"org"`, `"user-local"`, or `"default-bundle"`
* `enabled_via`: how the plugin was enabled: `"default-enable"`, `"org-policy"`, `"admin-install"`, `"seed-mount"`, or `"user-install"`. The `"admin-install"` value means the plugin is set to required or auto-install in [**Organization settings**](https://claude.ai/admin-settings/skills?tab=inventory). Before v2.1.246, Claude Code reported these plugins as `"user-install"` or `"seed-mount"`
* `plugin_id_hash`: deterministic hash of the plugin name and marketplace, sent only to your configured exporter. Lets you count the distinct third-party plugins loaded across your fleet without recording their names. For [plugins synced from claude.ai](/docs/en/plugins/loading#synced-plugins), Claude Code hashes the plugin name with the marketplace name that claude.ai reports for the plugin, or with `synced` otherwise. Before v2.1.246, Claude Code didn't use the marketplace name claude.ai reports in the hash
* `has_hooks`: whether the plugin contributes hooks, through [hook configuration](/docs/en/plugins/components#hooks) or as a [mod](/docs/en/plugins/mods/overview#how-a-mod-works)
* `has_mcp`: whether the plugin contributes MCP servers
* `host_owned_mcp`: `true` when the SDK host manages this plugin's MCP connections and Claude Code skipped reading the plugin's MCP server configuration, `false` otherwise
* `skill_path_count`: number of skill directories the plugin declares
* `command_path_count`: number of command directories the plugin declares
* `agent_path_count`: number of agent directories the plugin declares
* `safe_mode`: `"true"` when the session was started with [`--safe-mode`](/docs/en/cli-reference#cli-flags), `"false"` otherwise. In safe mode, this event also fires for plugins that don't load. Requires Claude Code v2.1.169 or later

#### Skill activated event

Logged when a skill is invoked, whether Claude calls it through the Skill tool or you run it as a `/` command.

**Event Name**: `claude_code.skill_activated`

**Attributes**:

* All [standard attributes](#standard-attributes)
* `event.name`: `"skill_activated"`
* `event.timestamp`: ISO 8601 timestamp
* `event.sequence`: per-process counter for ordering events, described under [Event correlation attributes](#event-correlation-attributes)
* `skill.name`: Name of the skill. For user-defined and third-party plugin skills the value is the placeholder `"custom_skill"` unless `OTEL_LOG_TOOL_DETAILS=1`
* `invocation_trigger`: How the skill was triggered (`"user-slash"`, `"claude-proactive"`, or `"nested-skill"`)
* `skill.source`: Where the skill was loaded from (for example, `"bundled"`, `"userSettings"`, `"projectSettings"`, `"plugin"`)
* `skill.kind`: `"workflow"` when the skill is a workflow skill. Absent otherwise
* `plugin.name` (when `OTEL_LOG_TOOL_DETAILS=1` or the plugin is from an official marketplace): Name of the owning plugin when the skill is provided by a plugin
* `marketplace.name` (when `OTEL_LOG_TOOL_DETAILS=1` or the plugin is from an official marketplace): Marketplace the owning plugin was installed from, when the skill is provided by a plugin

#### At mention event

Logged when Claude Code resolves an `@`-mention in a prompt. Not every mention emits an event: early-exit paths such as permission denials, oversized files, PDF reference attachments, and directory listing failures return without logging.

Each time Claude Code reads a prompt, it logs at most 100 events with a `mention_type` of `"agent"` and 100 with `"mcp_resource"`. Mentions past either limit still resolve but emit no event.

**Event Name**: `claude_code.at_mention`

**Attributes**:

* All [standard attributes](#standard-attributes)
* `event.name`: `"at_mention"`
* `event.timestamp`: ISO 8601 timestamp
* `event.sequence`: per-process counter for ordering events, described under [Event correlation attributes](#event-correlation-attributes)
* `mention_type`: Type of mention (`"file"`, `"directory"`, `"agent"`, `"mcp_resource"`, `"peer"`). The `"peer"` value means you mentioned [one of your other Claude Code sessions](/docs/en/cross-session-messaging). Requires Claude Code v2.1.232 or later
* `success`: Whether the mention resolved successfully (`"true"` or `"false"`)

#### API retries exhausted event

Logged once when an API request fails after more than one attempt. Emitted alongside the final `api_error` event.

**Event Name**: `claude_code.api_retries_exhausted`

**Attributes**:

* All [standard attributes](#standard-attributes)
* `event.name`: `"api_retries_exhausted"`
* `event.timestamp`: ISO 8601 timestamp
* `event.sequence`: per-process counter for ordering events, described under [Event correlation attributes](#event-correlation-attributes)
* `model`: Model used
* `error`: Final error message
* `status_code`: HTTP status code as a number. Absent for non-HTTP errors.
* `total_attempts`: Total number of attempts made
* `total_retry_duration_ms`: Total wall-clock time across all attempts
* `speed`: `"fast"` or `"normal"`

#### Hook registered event

Logged once per configured hook at session start. Use this event to inventory which hooks are active across your fleet, as a complement to the per-execution `hook_execution_start` and `hook_execution_complete` events.

**Event Name**: `claude_code.hook_registered`

**Attributes**:

* All [standard attributes](#standard-attributes)
* `event.name`: `"hook_registered"`
* `event.timestamp`: ISO 8601 timestamp
* `event.sequence`: per-process counter for ordering events, described under [Event correlation attributes](#event-correlation-attributes)
* `hook_event`: hook event type, such as `"PreToolUse"` or `"PostToolUse"`
* `hook_type`: hook implementation type: `"command"`, `"prompt"`, `"mcp_tool"`, `"http"`, or `"agent"`
* `hook_source`: where the hook is defined: `"userSettings"`, `"projectSettings"`, `"localSettings"`, `"flagSettings"`, `"policySettings"`, or `"pluginHook"`
* `safe_mode`: `"true"` when the session was started with [`--safe-mode`](/docs/en/cli-reference#cli-flags), `"false"` otherwise. Requires Claude Code v2.1.169 or later
* `hook_matcher` (when `OTEL_LOG_TOOL_DETAILS=1`): the matcher string from the hook configuration, when one is set
* `plugin.name` (when `hook_source` is `"pluginHook"`): name of the contributing plugin. For plugins outside the official marketplace and built-in bundle the value is `"third-party"` unless `OTEL_LOG_TOOL_DETAILS=1`
* `plugin_id_hash` (when `hook_source` is `"pluginHook"`): deterministic hash of the plugin name and marketplace, sent only to your configured exporter. Lets you count distinct contributing plugins without recording their names. Claude Code computes it as described under the [plugin loaded event](#plugin-loaded-event)

#### Hook execution start event

Logged when one or more hooks begin executing for one of these hook events:

* **Tool calls**: `PreToolUse`, `PostToolUse`, `PostToolUseFailure`, `PostToolBatch`, `PermissionRequest`, `PermissionDenied`
* **Prompts and turns**: `UserPromptSubmit`, `UserPromptExpansion`, `PreSkillShellCommand`, `Stop`
* **Subagents and tasks**: `SubagentStart`, `SubagentStop`, `TaskCreated`, `TaskCompleted`, `TeammateIdle`
* **Sessions and models**: `SessionStart`, `Setup`, `PreModelSwitch`, `PostModelSwitch`

**Event Name**: `claude_code.hook_execution_start`

**Attributes**:

* All [standard attributes](#standard-attributes)
* `event.name`: `"hook_execution_start"`
* `event.timestamp`: ISO 8601 timestamp
* `event.sequence`: per-process counter for ordering events, described under [Event correlation attributes](#event-correlation-attributes)
* `hook_event`: Hook event type, such as `"PreToolUse"` or `"PostToolUse"`
* `hook_name`: Full hook name including matcher, such as `"PreToolUse:Write"`
* `num_hooks`: Number of matching hook commands
* `managed_only`: `"true"` when only managed-policy hooks are permitted
* `hook_source`: `"policySettings"` or `"merged"`
* `safe_mode`: `"true"` when the session was started with [`--safe-mode`](/docs/en/cli-reference#cli-flags), `"false"` otherwise. Requires Claude Code v2.1.169 or later
* `hook_definitions`: JSON-serialized hook configuration. Included only when both detailed beta tracing and `OTEL_LOG_TOOL_DETAILS=1` are enabled

#### Hook execution complete event

Reports the results of the hooks counted in a [hook execution start event](#hook-execution-start-event).

**Event Name**: `claude_code.hook_execution_complete`

**Attributes**:

* All [standard attributes](#standard-attributes)
* `event.name`: `"hook_execution_complete"`
* `event.timestamp`: ISO 8601 timestamp
* `event.sequence`: per-process counter for ordering events, described under [Event correlation attributes](#event-correlation-attributes)
* `hook_event`: Hook event type
* `hook_name`: Full hook name including matcher
* `num_hooks`: Number of matching hook commands
* `num_success`: Count that completed successfully
* `num_blocking`: Count that returned a blocking decision
* `num_non_blocking_error`: Count that failed without blocking
* `num_cancelled`: Count cancelled before completion
* `total_duration_ms`: Wall-clock duration of all matching hooks
* `stdout_chars`: Total characters of stdout across the matching hooks that succeeded. Requires Claude Code v2.1.280 or later
* `additional_context_chars`: Total characters of `additionalContext` returned by the matching hooks. Requires Claude Code v2.1.280 or later
* `system_message_chars`: Total characters of `systemMessage` returned by the matching hooks. Requires Claude Code v2.1.280 or later
* `initial_user_message_chars`: Total characters of `initialUserMessage` returned by the matching hooks. Requires Claude Code v2.1.280 or later
* `num_outputs_persisted`: Number of hook outputs over the [10,000-character cap](/docs/en/hooks#json-output) that Claude Code saved to a file. Requires Claude Code v2.1.280 or later
* `managed_only`: `"true"` when only managed-policy hooks are permitted
* `hook_source`: `"policySettings"` or `"merged"`
* `safe_mode`: `"true"` when the session was started with [`--safe-mode`](/docs/en/cli-reference#cli-flags), `"false"` otherwise. Requires Claude Code v2.1.169 or later
* `hook_definitions`: JSON-serialized hook configuration. Included only when both detailed beta tracing and `OTEL_LOG_TOOL_DETAILS=1` are enabled

#### Hook plugin metrics event

Logged when an official-marketplace plugin hook emits per-invocation metrics. Use this event to monitor plugin behavior such as finding rates, costs, and durations from your own observability stack.

**Event Name**: `claude_code.hook_plugin_metrics`

**Attributes**:

* All [standard attributes](#standard-attributes)
* `event.name`: `"hook_plugin_metrics"`
* `event.timestamp`: ISO 8601 timestamp
* `event.sequence`: per-process counter for ordering events, described under [Event correlation attributes](#event-correlation-attributes)
* `plugin_id`: plugin identifier in `<name>@<marketplace>` form
* `hook_event`: hook event type that emitted the metrics
* Up to 20 plugin-emitted metric keys. Names match `^[a-z][a-z0-9_]{0,39}$`. Values are Boolean or number.

#### Compaction event

Logged when conversation compaction completes.

**Event Name**: `claude_code.compaction`

**Attributes**:

* All [standard attributes](#standard-attributes)
* `event.name`: `"compaction"`
* `event.timestamp`: ISO 8601 timestamp
* `event.sequence`: per-process counter for ordering events, described under [Event correlation attributes](#event-correlation-attributes)
* `trigger`: `"auto"` or `"manual"`
* `success`: `"true"` or `"false"`
* `duration_ms`: Compaction duration
* `pre_tokens`: Approximate token count before compaction
* `post_tokens`: Approximate token count after compaction
* `error`: Error message when compaction failed
* `precompute_reuse`: Only set when `trigger` is `"manual"`, or when `trigger` is `"auto"` for an [idle compaction](/docs/en/settings-reference#idlecompaction) in an interactive terminal session. Auto-compaction can prepare a summary in the background before the context window fills, and this attribute records whether the compaction reused that prepared summary. `"hit"` means it was reused; `"miss_custom_instructions"`, `"miss_hook"`, and `"miss_not_ready"` give the reason a fresh summary was computed instead

#### Subagent completed event

Logged when a [subagent](/docs/en/sub-agents) finishes and returns its result to the conversation that started it. Use it to roll up tool use and run time by subagent type; for token or cost rollups, use the [token counter](#token-counter) and [cost counter](#cost-counter) filtered to `query_source` `"subagent"`, since this event's `total_tokens` covers only the final request. The `"subagent"` category also counts requests from agent-based hooks, which emit no subagent event.

**Event Name**: `claude_code.subagent_completed`

**Attributes**:

* All [standard attributes](#standard-attributes)
* `event.name`: `"subagent_completed"`
* `event.timestamp`: ISO 8601 timestamp
* `event.sequence`: per-process counter for ordering events, described under [Event correlation attributes](#event-correlation-attributes)
* `agent_type`: The subagent type. Built-in agent names and agents from official-marketplace plugins appear verbatim; other agent names are replaced with `"custom"` unless `OTEL_LOG_TOOL_DETAILS=1` is set
* `agent.source`: Where the agent definition came from: `built-in`, `plugin`, or the settings source that defined a custom agent, such as `userSettings` or `projectSettings`
* `is_built_in`: Whether the subagent is a built-in agent type
* `is_async`: Whether the subagent ran in the [background](/docs/en/sub-agents#run-subagents-in-foreground-or-background)
* `total_tokens`: The token footprint of the subagent's final API request: that one request's input, cache creation, cache read, and output tokens, roughly the subagent's context size at completion. Not a sum across the run
* `total_tool_uses`: Number of tool calls the subagent made across the whole run, excluding [`SubagentHandback`](/docs/en/tools-reference)
* `duration_ms`: Run time in milliseconds
* `model`: The model the subagent was resolved to run
* `final_model`: The model that produced the subagent's final response, which differs from `model` after a mid-run switch such as a fallback
* `model_swapped`: Whether more than one model served the subagent's requests
* `plugin_id_hash`, `plugin.name`: Present for plugin-provided agents. Official-marketplace plugin names appear verbatim; other plugin names are replaced with `"third-party"` unless `OTEL_LOG_TOOL_DETAILS=1` is set

#### Feedback survey event

Logged when a session quality survey is shown or answered. See [Session quality surveys](/docs/en/data-usage#session-quality-surveys) for what the surveys collect and how to control them.

**Event Name**: `claude_code.feedback_survey`

**Attributes**:

* All [standard attributes](#standard-attributes)
* `event.name`: `"feedback_survey"`
* `event.timestamp`: ISO 8601 timestamp
* `event.sequence`: per-process counter for ordering events, described under [Event correlation attributes](#event-correlation-attributes)
* `event_type`: Survey lifecycle event, for example `"appeared"`, `"responded"`, or `"transcript_prompt_appeared"`
* `appearance_id`: Unique ID linking the events emitted for one survey instance
* `survey_type`: Which survey produced the event. `"session"` is the "How is Claude doing?" rating prompt
* `response`: The user's selection on `responded` events
* `enabled_via_override`: `true` when [`CLAUDE_CODE_ENABLE_FEEDBACK_SURVEY_FOR_OTEL`](/docs/en/env-vars) is set. Emitted as a Boolean, not a string. Present on `session` survey events. Filter on this attribute to confirm the override is applied across a fleet

#### Retention sweep event

Logged once per run of the retention cleanup sweep, which deletes [session transcripts and other application data](/docs/en/claude-directory#cleaned-up-automatically) older than the [`cleanupPeriodDays`](/docs/en/settings-reference#cleanupperioddays) setting. Claude Code runs the sweep in the background at most once per session, and a run that deletes nothing still emits the event. If Claude Code ran the sweep in any session on the same machine in the last 24 hours, it delays this session's sweep by at least 10 minutes, so a session that exits sooner emits nothing. When you run `claude -p` with `--bare`, Claude Code doesn't run the sweep and emits nothing.

Like every OTel event on this page, it goes only to the telemetry backend you configure. Requires Claude Code v2.1.227 or later.

Read `result` to see whether the sweep ran:

* `"complete"`: the sweep ran, and the event carries its counts
* `"skipped"`: Claude Code couldn't safely determine the retention period, so it paused the sweep and the event carries no counts. If `skip_reason` is `"settings_unknowable"` or `"settings_invalid_key_set"`, fix any settings error that `/status` reports on that machine so a later session can run the sweep

When [managed settings](/docs/en/server-managed-settings) set `cleanupPeriodDays`, the managed value pins the retention period and the sweep runs even when a settings file in a lower-priority scope is broken or invalid.

**Event Name**: `claude_code.retention_sweep`

**Attributes**:

* All [standard attributes](#standard-attributes)
* `event.name`: `"retention_sweep"`
* `event.timestamp`: ISO 8601 timestamp
* `event.sequence`: per-process counter for ordering events, described under [Event correlation attributes](#event-correlation-attributes)
* `result`: `"complete"` when the sweep ran, `"skipped"` when Claude Code paused it
* `period_days`: The retention period the sweep started with, in days: `cleanupPeriodDays` from merged settings, with any change from a [`settings.read` hook](/docs/en/plugins/mods/events#settings-read-hook) applied. `30` when that leaves the key unset. On skipped events, the value the sweep would have used, computed from the settings sources Claude Code could read
* `used_default`: `"true"` when `period_days` fell back to `30`, `"false"` otherwise. On complete events, `"true"` means the 30-day default applied
* `skip_reason`: Why Claude Code paused the sweep. Present only when `result` is `"skipped"`:
  * `"user_source_disabled"`: User settings are excluded, for example by the [`--setting-sources`](/docs/en/cli-reference#cli-flags) flag or the SDK's [`settingSources`](/docs/en/agent-sdk/typescript#options) option, and no enabled source provides `cleanupPeriodDays`
  * `"settings_unknowable"`: A settings source couldn't be read or parsed, so `cleanupPeriodDays` or `desktopSessionCleanupPeriodDays` may be set to a value Claude Code can't see
  * `"settings_invalid_key_set"`: Settings have validation errors and `cleanupPeriodDays` or `desktopSessionCleanupPeriodDays` is explicitly set, so falling back to the default could delete or keep files against that setting
  * `"remote_settings_unknowable"`: A session in Claude Desktop's Code tab on a third-party deployment requested [server-managed settings](/docs/en/server-managed-settings). It received no usable response, so `cleanupPeriodDays` may be set to a value Claude Code can't see
* `transcripts_deleted`: Number of session transcripts, the top-level `~/.claude/projects/*/*.jsonl` files, that the sweep deleted
* `transcripts_exempted_desktop`: Number of transcripts past the retention period that the sweep kept under the [Claude Desktop and Cowork rule](/docs/en/claude-directory#cleaned-up-automatically). These don't count toward `files_past_cutoff`. Requires Claude Code v2.1.248 or later
* `session_files_deleted`: Number of artifacts the session-files sweep deleted: transcripts plus per-session companion files such as sidecars, recordings, and tool results
* `artifacts_deleted`: Total items the sweep deleted across the data directories it covers, including the session files. Some sweeps count a whole removed directory tree as one item and a few cleanup passes don't contribute to the counter, so treat the value as a floor rather than an exact file count
* `files_retained_fresh`: Files inspected and left in place because they're still within the retention period. Only per-file sweeps count these, so the value is a floor; a nonzero value is the normal steady state
* `files_past_cutoff`: Files older than the retention period that the sweep failed to delete, for example because of a permission error or a file held open. The count also includes each stale folder the sweep finds under `skills/synced/` or `plugins/synced/`, whether or not it moves the folder to the trash. Apart from those folders, a value above zero means files outlived the configured retention period; zero isn't proof that none did, because a failed removal of a whole directory counts toward `error_count` instead
* `error_count`: Number of errors the sweep encountered while listing or deleting files

#### Managed settings resolved event

Logged with the [managed settings](/docs/en/managed-settings) a session resolved: once at session start, again when either the managed settings or the [policy helper](/docs/en/managed-settings#compute-the-policy-with-a-helper-program)'s state changes during the session, and when Claude Code refuses to start or ends the session for one of the reasons the `error.type` attribute lists.
Use this event to find machines running on an unexpected managed source, machines whose policy helper is failing, and the reason a machine refused to start.
Requires Claude Code v2.1.274 or later.

By default, the event carries the managed sources and the policy helper's state but not the settings themselves. To add the redacted `managed_settings.settings` attribute and the `managed_settings.resolved_sha256` digest, set `OTEL_LOG_MANAGED_SETTINGS=1`:

* Set it in the `env` block of managed settings, user settings, or `--settings`, or in the environment you launch Claude Code with. A value in project or local settings doesn't turn it on, because a cloned repository can write them.
* Server-managed settings can set it without showing the [security approval dialog](/docs/en/server-managed-settings#security-approval-dialogs), because the variable only adds your organization's own redacted policy to an event your organization already receives.

In an interactive session in a folder you haven't [trusted](/docs/en/permissions#what-runs-before-you-trust-a-folder), Claude Code doesn't export the refusal event.

**Event Name**: `claude_code.managed_settings_resolved`

**Attributes**:

* All [standard attributes](#standard-attributes)
* `event.name`: `"managed_settings_resolved"`
* `event.timestamp`: ISO 8601 timestamp
* `event.sequence`: per-process counter for ordering events, described under [Event correlation attributes](#event-correlation-attributes)
* `managed_settings.trigger`: `"startup"` for the session-start event, `"change"` when the managed settings or the policy helper's state changed later in the session, or `"refused"` when a managed settings policy stopped the session. Claude Code sends a `change` event only when an attribute differs from the last event it sent, and a changed setting value counts even when `OTEL_LOG_MANAGED_SETTINGS` is off
* `error.type`: why Claude Code stopped the session. Present only on `refused` events:
  * `"helper_failed"`: a [policy helper run failed](/docs/en/settings-reference#helper-failures)
  * `"policy_invalid"`: the managed settings contain an error that stops Claude Code from starting, or an admin source failed to load for a reason other than a denied read, so Claude Code can't check organization login or provider enforcement
  * `"provider_not_allowed"`: the session would use an API provider, or send a provider's traffic to a host, that the managed [`allowedProviders`](/docs/en/settings-reference#allowedproviders) list doesn't allow. Requires Claude Code v2.1.285 or later
  * `"consent_rejected"`: the user rejected the [security approval dialog](/docs/en/server-managed-settings#security-approval-dialogs) for server-managed settings
  * `"force_refresh_failed"`: the settings fetch that [`forceRemoteSettingsRefresh`](/docs/en/settings-reference#forceremotesettingsrefresh) requires failed
  * `"gateway_rejected"`: a [Claude apps gateway](/docs/en/claude-apps-gateway) answered the managed settings load with HTTP 403
  * `"version_below_minimum"`: this version of Claude Code is below [`requiredMinimumVersion`](/docs/en/settings-reference#requiredminimumversion) or above [`requiredMaximumVersion`](/docs/en/settings-reference#requiredmaximumversion)
  * `"_OTHER"`: a cause that has no dedicated value, such as a gateway settings load that failed for another reason
* `managed_settings.sources`: every managed source that delivers at least one [policy key](/docs/en/managed-settings#how-claude-code-combines-managed-sources), highest priority first, including sources whose keys don't take effect under `first-wins`. A source that carries only control keys, or that Claude Code couldn't read, isn't listed. Emitted as an array of strings, empty when no managed source delivers a policy key. The values are:
  * `"remote"`: server-managed or gateway-delivered settings
  * `"plist"` or `"hklm"`: the MDM or OS-level policy
  * `"file"`: managed settings files and drop-ins
  * `"parent"`: settings an [embedding host](/docs/en/managed-settings#let-an-embedding-host-add-policy) supplies
  * `"hkcu"`: the [Windows HKCU registry value](/docs/en/managed-settings#where-each-mechanism-stores-the-policy), when Claude Code [selects it](/docs/en/managed-settings#how-claude-code-combines-managed-sources)
* `managed_settings.source_behavior`: the [`managedSourcesBehavior`](/docs/en/settings-reference#managedsourcesbehavior) value Claude Code read, `"first-wins"` or `"merge"`. `"first-wins"` when no source sets the key
* `managed_settings.helper.state`: state of the policy helper that the selected MDM or file source configures:
  * `"ok"`: the helper's output serves as the managed settings
  * `"bad_path"`, `"not_a_file"`, `"exit_nonzero"`, `"timed_out"`, `"oversize"`, `"parse_failed"`, `"envelope_invalid"`, or `"schema_rejected"`: the helper's last run failed. [Helper failures](/docs/en/settings-reference#helper-failures) describes the cases
  * `"none"`: no helper is configured, or the source that configures it isn't an MDM policy or managed settings file
* `managed_settings.helper.applied`: `"output"` while the helper's own output serves as the managed settings, `"none"` when it doesn't
* `managed_settings.helper.entry`: `"policyHelper"` when Claude Code selected a [`policyHelper`](/docs/en/settings-reference#policyhelper). Absent when it selected no helper
* `managed_settings.helper.path`: the helper's configured [`path`](/docs/en/settings-reference#policyhelper-path). Present whenever Claude Code selected a helper, whether or not `OTEL_LOG_MANAGED_SETTINGS` is set
* `managed_settings.resolved_sha256` (when `OTEL_LOG_MANAGED_SETTINGS=1`): SHA-256 of the resolved managed settings before redaction, serialized as JSON with keys sorted recursively and no whitespace. Machines with the same digest resolved the same managed settings. The event carries the digest only with the opt-in because a short policy can be recovered by hashing guesses. Absent when no managed settings resolved, and on `refused` events
* `managed_settings.settings` (when `OTEL_LOG_MANAGED_SETTINGS=1`): the names and shape of the resolved managed settings as a JSON string, with the values redacted. Absent on `refused` events. Claude Code builds it from its settings schema:

  * A setting name the schema declares is exported, and a key it doesn't declare is left out
  * Booleans, numbers, and string values the schema restricts to a fixed set of options, such as `permissions.defaultMode`, are exported as-is. `sandbox.network.httpProxyPort` and `sandbox.network.socksProxyPort` are exported as `"[REDACTED]"`
  * Every other string, such as `model`, `apiKeyHelper`, every `env` value, every URL, and every command, is exported as `"[REDACTED]"`
  * The entry names of maps, such as `env` variable names and plugin IDs, are exported as-is. A setting whose entries the schema doesn't type, such as `vimInsertModeRemaps`, is exported as a single `"[REDACTED]"`, and `sandbox.ignoreViolations` is exported as a list of its path lists without the command patterns
  * A list keeps its length, with each entry redacted by the same rules
  * A `permissions.allow`, `permissions.deny`, or `permissions.ask` rule is exported as its tool name with the content redacted, such as `Read([REDACTED])`, when the tool is built into this version of Claude Code or is an `mcp__` reference such as `mcp__jira__create_issue`. Any other rule is exported as `"[REDACTED]"`
  * Hooks follow the same rules, so fixed-option and numeric fields such as `type` and `timeout` show, while each command, URL, `matcher`, and `if` condition is exported as `"[REDACTED]"`

  For example, managed settings with `apiKeyHelper`, two `env` variables, and a deny rule are exported as `{"apiKeyHelper":"[REDACTED]","env":{"HTTPS_PROXY":"[REDACTED]","CLAUDE_CODE_ENABLE_TELEMETRY":"[REDACTED]"},"permissions":{"deny":["Read([REDACTED])"]}}`.

  Claude Code cuts the value at 8 KB of UTF-8, and the cut value isn't valid JSON
* `managed_settings.settings_truncated` (when `managed_settings.settings` is present): `true` when Claude Code cut `managed_settings.settings` at 8 KB, `false` otherwise. Emitted as a Boolean, not a string

#### Mobile simulator action event

Records an action that Claude Desktop's built-in [iOS Simulator](/docs/en/desktop-ios-simulator) tools handled, such as a tap that Claude requested. Some simulator tool calls, such as those that Claude Code rejects, don't send this event. Requires Claude Code v2.1.213 or later.

**Event Name**: `claude_code.host.mobile_simulator.action`

Attribute keys that Claude Desktop supplies start with `sdk_host.`, and their values are strings. They appear whether or not you set `OTEL_LOG_TOOL_DETAILS`. If you set that variable to `1`, the [tool result event](#tool-result-event) includes the tool's arguments, such as typed text and unredacted URLs.

**Attributes**:

* All [standard attributes](#standard-attributes)
* `event.name`: `"host.mobile_simulator.action"`
* `event.timestamp`: ISO 8601 timestamp
* `event.sequence`: per-process counter for ordering events, described under [Event correlation attributes](#event-correlation-attributes)
* `event_origin`: `"sdk_host"`
* `event_origin_server`: `"ccd_session"`
* `sdk_host.device_platform`: `"ios"` for calls to the iOS Simulator tools
* `sdk_host.tool_name`: The tool that the call reached, in the `mcp__<server>__<tool>` form, such as `"mcp__Claude_Code_iOS_Simulator__control"`
* `sdk_host.action`: The simulator action, such as `"tap"`. The value is `"unknown"` for some invalid calls, such as one that names two devices. When Claude Desktop connects to a simulator for a `launch` call that needs the user's approval, it can also record an `"attach"` action that Claude didn't request
* `sdk_host.decision`: The constant `"accept"`, including when the simulator tool itself refuses the call, such as for a device that the user didn't allow. To find calls that Claude Code rejects by permission policy, query [Tool decision events](#tool-decision-event) with `decision: "reject"` instead
* `sdk_host.success`: `"true"` or `"false"`, from the tool call's final result
* `sdk_host.duration_ms`: How long the call ran, in milliseconds
* `sdk_host.device_specified`: `"true"` when the call named a target device, `"false"` otherwise
* `sdk_host.device_id`: The device that the call targeted, such as a simulator's unique device identifier (UDID) in uppercase. Absent when Claude Desktop found no device for the call, and on some actions, such as `build`
* `sdk_host.device_id_kind`: The kind of identifier in `sdk_host.device_id`, such as `"udid"`
* `sdk_host.error_type`: Present when `sdk_host.success` is `"false"`. A short category such as `"no_device"` or `"tool_error"`, or the name of the error's type, not the error's message

##### Per-action attributes

For some `sdk_host.action` values, the event has more attributes, including:

* `sdk_host.url` and `sdk_host.url_scheme` on `open_url` calls. Claude Desktop removes any user name and password and replaces query values and the fragment with `redacted`. It keeps the host and path, and can keep query parameter names. For a `file:` URL or one with no host, it sends only the scheme
* `sdk_host.bundle_id` on `launch` calls: the app's bundle identifier, or `"invalid"` when it fails validation
* `sdk_host.button_name` on `button` calls: the hardware button that the call named, for example `"HOME"`
* `sdk_host.text_length` on `text` calls: the length of the text that the call asked to type
* `sdk_host.point_count` on `touch_path` and `touch2_path` calls: the number of gesture samples
* `sdk_host.action_state` on `press_key`, `set_appearance`, `set_keyboard`, and `rotate` calls: the option that the action named, such as `"return"` for the key pressed or `"left"` for the rotation
* `sdk_host.action_state` on `tap` calls that pick an on-screen element by its text: which of the element's properties the call compared with that text. One of `"label"` (the default), `"value"`, or `"role"`. The text itself isn't in this event
* `sdk_host.screen_read` on some calls that ask to read the screen after the action: whether reading it gave Claude the accessibility tree. The tree lists the elements and text on the screen. With `"agreed"`, `"changing"`, `"spinner"`, or `"unchanged"`, Claude got the tree; with `"failed"`, `"stopped"`, or `"two_screens"`, it didn't. The tree itself isn't in this event

## Interpret metrics and events data

The exported metrics and events support a range of analyses:

### Usage monitoring

| Metric | Analysis Opportunity |
| - | - |
| `claude_code.token.usage` | Break down by token [`type`](#token-counter), user, team, model, `skill.name`, `plugin.name`, or `agent.name` |
| `claude_code.lines_of_code.count` | Measure productivity by tracking code additions and removals, broken down by model |
| `claude_code.commit.count` & `claude_code.pull_request.count` | Understand impact on development workflows |

To compare active users across surfaces, set `OTEL_METRICS_INCLUDE_ENTRYPOINT=true` to add [`app.entrypoint`](#standard-attributes) to metrics and events. Then count distinct `user.account_uuid` values per entrypoint on [`claude_code.user_prompt`](#user-prompt-event) events, or on `claude_code.token.usage` if you export only metrics. For example, use `cli` for interactive CLI sessions, and group `claude-desktop`, `claude-desktop-3p`, and `remote_desktop` for the Claude Desktop Code tab.

`user.account_uuid` doesn't identify people in Claude Tag channel sessions and is missing from sessions with no Claude account: see [Attribute actions to users](#attribute-actions-to-users). When one person starts many sessions, or a session receives no prompt, [`claude_code.session.count`](#session-counter) goes up without adding an active user.

### Cost monitoring

The `claude_code.cost.usage` metric helps with:

* Tracking usage trends across teams or individuals
* Identifying high-usage sessions for optimization
* Attributing spend to specific skills, plugins, or subagent types via the `skill.name`, `plugin.name`, and `agent.name` attributes

> [!NOTE]
>
> Cost metrics are approximations. For official billing data, see [Manage costs for your organization](/docs/en/costs#manage-costs-for-your-organization).

### Alerting and segmentation

Common alerts to consider:

* Cost spikes
* Unusual token consumption
* High session volume from specific users

All metrics can be segmented by the [standard attributes](#standard-attributes). The `model` attribute is available on `claude_code.token.usage`, `claude_code.cost.usage`, and `claude_code.lines_of_code.count`.

Per-model breakdowns of commits can only be approximated by joining against the token or cost metrics on `session.id`, since one session can span multiple models. Filter the token or cost side to rows where `query_source` is `"main"` so auxiliary and subagent requests don't attribute the session's commits to a model that didn't make them.

### Detect retry exhaustion

Claude Code retries failed API requests internally and emits a single `claude_code.api_error` event only after it gives up, so the event itself is the terminal signal for that request.

The `attempt` attribute on the event records the number of attempts. `CLAUDE_CODE_MAX_RETRIES` defaults to 10 and is capped at 15; with [`CLAUDE_CODE_RETRY_WATCHDOG`](/docs/en/env-vars) set, the default is higher and there is no cap.

When the request exhausts all retries on a transient error, `attempt` is at most one more than that effective limit: 11 by default.

A lower value can still mean the retries ran out: `attempt` starts again from `1` each time Claude Code re-issues the request after a streaming failure.

To distinguish a session that recovered from one that stalled, look for a completed request after the `api_error` event:

1. Group events by `session.id`
2. Count a session as recovered if its main conversation has a later [`api_request` event](#api-request-event) with no `request_status`. The main conversation's `query_source` starts with `repl_main_thread` in an interactive terminal session and is `sdk` in a `claude -p` or Agent SDK session.

### Interpret higher request and token counts after upgrading Claude Code

From v2.1.349, Claude Code logs requests that earlier versions sent without logging, so your dashboards can show higher request counts, token totals, and costs after you upgrade. The added [`api_request` events](#api-request-event) cover cancelled or failed responses, marked with `request_status`, and background requests such as model validation, quota, and API key checks.

To exclude those checks from a count of requests or active users, filter out events whose `query_source` is `"model_validation"`, `"quota_check"`, or `"verify_api_key"`.

### Event analysis

The event data describes each Claude Code interaction in detail:

**Tool usage patterns**: analyze tool result events to identify:

* Most frequently used tools
* Tool success rates
* Average tool execution times
* Error patterns by tool type

**Performance monitoring**: track API request durations and tool execution times to identify performance bottlenecks.

### Map input tokens to OpenTelemetry GenAI semantic conventions

These input token counts exclude tokens read from or written to the [prompt cache](/docs/en/prompt-caching):

* `input_tokens` on the [`claude_code.llm_request`](#span-attributes) span and the [`api_request`](#api-request-event) event
* The `"input"` type of the [`claude_code.token.usage`](#token-counter) metric

The [OpenTelemetry GenAI semantic conventions](https://github.com/open-telemetry/semantic-conventions-genai) recommend an input total that includes cache reads and writes. Get that total one of these ways:

* From the `claude_code.llm_request` span: read `gen_ai.usage.input_tokens`. Requires Claude Code v2.1.331 or later
* From the span or event: add `input_tokens`, `cache_read_tokens`, and `cache_creation_tokens`
* From the `claude_code.token.usage` metric: add its `"input"`, `"cacheRead"`, and `"cacheCreation"` types

The conventions also define separate attributes for cache reads and cache writes:

* `cache_read_tokens` maps to `gen_ai.usage.cache_read.input_tokens`
* `cache_creation_tokens` maps to `gen_ai.usage.cache_write.input_tokens`. Older versions of the conventions name the cache write attribute `gen_ai.usage.cache_creation.input_tokens`, so use the name your backend expects.

## Audit security events

OpenTelemetry events are the audit data source for Claude Code activity. You can [send them to a Security Information and Event Management (SIEM) platform](#send-events-to-a-siem).

### Attribute actions to users

The [standard attributes](#standard-attributes) on each event include the authenticated user's identity: `user.email`, `user.account_uuid`, `user.account_id`, and `organization.id` when signed in with a Claude account or, in a [cloud session](/docs/en/claude-code-on-the-web), when the session's own credentials carry them, plus `user.id` and the per-session `session.id`. `user.id` is an installation-scoped identifier, except in sessions signed in to a [Claude apps gateway](/docs/en/claude-apps-gateway) through `/login`, where it is the IdP subject from the gateway-issued token.

In a session a developer starts, MCP tool calls, Bash commands, and file edits are therefore attributed to that developer. Claude Code doesn't act under a separate service account there. In Claude Tag channel sessions, Claude works as your organization's [shared identity](https://claude.com/docs/claude-tag/concepts/agent-identity) instead.

#### Add user identity to API key and cloud provider sessions

When Claude Code authenticates with a direct API key, or against Amazon Bedrock, Google Cloud's Agent Platform, or Microsoft Foundry, the `user.id` attribute identifies only the installation. To attach user identity, set `OTEL_RESOURCE_ATTRIBUTES` per user in the [managed settings](#administrator-configuration) file, with any [team attributes](#multi-team-organization-support) in the same value. Claude apps gateway sessions signed in through `/login` already include [user identity](#standard-attributes).

This example adds a user's email address and directory ID to each event:

```json theme={null}
{
  "env": {
    "OTEL_RESOURCE_ATTRIBUTES": "enduser.id=jdoe@example.com,enduser.directory_id=S-1-5-21-..."
  }
}
```

### Audit MCP activity

To capture MCP server activity with call detail, enable the logs exporter and set `OTEL_LOG_TOOL_DETAILS=1`.

MCP operations then produce structured events with details such as the server name, tool name, and call arguments alongside the standard identity attributes:

| Event | What it records for MCP |
| - | - |
| `mcp_server_connection` | Server connect, disconnect, and connection failure with `server_name`, `transport_type`, `server_scope`, and error detail |
| `tool_result` | MCP tool calls that ran without being interrupted, with `tool_name` and `mcp_server_scope`, a `tool_parameters` payload containing `mcp_server_name` and `mcp_tool_name`, and a `tool_input` payload containing the call arguments |
| `tool_decision` | Whether the call was allowed or denied, whether the decision came from config, a hook, or the user, and a `tool_parameters` payload containing `mcp_server_name` and `mcp_tool_name` |

Without `OTEL_LOG_TOOL_DETAILS`, these events drop the identifying detail:

* `tool_result`: keeps `mcp_server_scope` and a `tool_name` redacted to the literal `"mcp_tool"` for user-configured servers, omits argument content. For Claude Desktop's in-process servers, in sessions Claude Desktop owns, it also keeps the `mcp_server_name`/`mcp_tool_name` pair inside `tool_parameters`
* `tool_decision`: keeps `tool_source` and a `tool_name` redacted to the literal `"mcp_tool"` for user-configured servers, omits argument content. For Claude Desktop's in-process servers, in sessions Claude Desktop owns, it also keeps the `mcp_server_name`/`mcp_tool_name` pair inside `tool_parameters`
* `mcp_server_connection`: omits `server_name` and the error message, but keeps `is_plugin`, `plugin_id_hash`, and `plugin.name`, with non-Anthropic plugin names redacted to the literal `"third-party"`, so plugin-provided servers remain distinguishable without detailed logging

### Map security questions to events

Rows for `safety_event` apply only to a session on v2.1.307 through v2.1.311 that [still sends the event](#safety-event).

For detection rules, the following table lists signals with the event and attributes to query:

| Signal | Event | Key attributes |
| - | - | - |
| Tool call allowed or denied, and where the decision came from, such as configuration, a hook, or the user | [`tool_decision`](#tool-decision-event) | `decision`, `source`, `classifier_verdict`, `permission_mode`, `tool_name`; `tool_parameters` when you set `OTEL_LOG_TOOL_DETAILS=1` |
| Which check refused a tool call or required a permission prompt for it | [`safety_event`](#safety-event) where `category` names the check, such as `"managed_policy"`, `"permission_rule"`, `"hook"`, or `"auto_mode_block"`. `decision` is `"reject"` for a call that didn't run. Some calls [have no safety event](#calls-without-a-safety-event) | `category`, `decision`, `reason_code`, `rule_source`, `tool_name`, `tool_use_id` |
| Auto mode classifier allowed or blocked a tool call, or Claude Code denied the call without a classifier verdict | [`tool_decision`](#tool-decision-event) where `classifier_verdict` is present. For a denial without a verdict, `classifier_verdict` is `"no_verdict"` or `"unavailable"` | `classifier_verdict`, `permission_mode`, `tool_name`; `classifier_category` when you set `OTEL_LOG_TOOL_DETAILS=1` |
| Which permission mode each tool call was checked in, including calls subagents make | [`tool_decision`](#tool-decision-event) | `permission_mode`, `session.id` |
| Tool call a hook refused | [`tool_decision`](#tool-decision-event) where `decision` is `"reject"` and `source` is `"hook"` | `decision`, `source`, `tool_use_id` |
| Which result or turn end a hook blocked | [`safety_event`](#safety-event) where `category` is `"hook_review"` | `category`, `hook_event`; `tool_use_id` for a tool call |
| Sandbox's network proxy refused a connection or request from a Bash or PowerShell command | [`safety_event`](#safety-event) where `sandbox_violation_count` is present and isn't `"0"` | `sandbox_violation_count`, `category`, `sandbox_enabled`, `tool_use_id` |
| `/login` and `/logout` commands | `auth` | `action`, `success`, `error_category` |
| MCP server connect or failure | `mcp_server_connection` | `status`, `server_name`, `is_plugin`, `error_code` |
| Plugin installed and its source | `plugin_installed` | `plugin.name`, `marketplace.name`, `marketplace.is_official` |
| Commands run and files touched | `tool_result` (executed) or [`tool_decision`](#tool-decision-event) (rejected Bash commands) with `OTEL_LOG_TOOL_DETAILS=1` | `tool_parameters`; `tool_input` (`tool_result` only) |
| Which managed settings sources a machine runs on, whether its policy helper is healthy, and why a machine refused to start | `managed_settings_resolved` | `managed_settings.trigger`, `managed_settings.sources`, `managed_settings.source_behavior`, `managed_settings.helper.state`, `error.type`; `managed_settings.settings` and `managed_settings.resolved_sha256` with `OTEL_LOG_MANAGED_SETTINGS=1` |
| Simulator tool actions in Claude Desktop | [`host.mobile_simulator.action`](#mobile-simulator-action-event) | `sdk_host.action`, `sdk_host.device_id`, `sdk_host.url`, `sdk_host.success` |

Claude Code emits the raw event stream only. Set up anomaly detection, baselining, correlation across sessions, and alerting in your SIEM or observability backend.

### Map egress paths to managed controls and events

The table pairs paths that can carry session content off a machine, plus local retention, with the [managed settings](/docs/en/managed-settings) keys that restrict them and the events that record them. For what Claude Code itself sends to Anthropic, such as `/feedback` reports, see [Data usage](/docs/en/data-usage). The names link to their reference entries, which give the values and defaults.

| Path | Managed controls | Events |
| - | - | - |
| Bash and PowerShell commands | [`sandbox.enabled`](/docs/en/settings-reference#sandbox-enabled), [`sandbox.failIfUnavailable`](/docs/en/settings-reference#sandbox-failifunavailable), [`sandbox.allowUnsandboxedCommands`](/docs/en/settings-reference#sandbox-allowunsandboxedcommands), [`sandbox.network.allowManagedDomainsOnly`](/docs/en/settings-reference#sandbox-network-allowmanageddomainsonly), [`sandbox.network.allowedDomains`](/docs/en/settings-reference#sandbox-network-alloweddomains) | [`tool_decision`](#tool-decision-event), [`tool_result`](#tool-result-event) |
| MCP servers | [`allowedMcpServers`](/docs/en/settings-reference#allowedmcpservers), [`allowManagedMcpServersOnly`](/docs/en/settings-reference#allowmanagedmcpserversonly), [`deniedMcpServers`](/docs/en/settings-reference#deniedmcpservers), [`managed-mcp.json`](/docs/en/managed-mcp) | [`mcp_server_connection`](#mcp-server-connection-event), `tool_decision`, `tool_result` |
| Hooks | [`allowManagedHooksOnly`](/docs/en/settings-reference#allowmanagedhooksonly), [`allowedHttpHookUrls`](/docs/en/settings-reference#allowedhttphookurls) | [`hook_registered`](#hook-registered-event), [`hook_execution_start`](#hook-execution-start-event), [`hook_execution_complete`](#hook-execution-complete-event) |
| Plugins | [`strictKnownMarketplaces`](/docs/en/settings-reference#strictknownmarketplaces), [`disableSideloadFlags`](/docs/en/settings-reference#disablesideloadflags), [`syncClaudeAiPlugins`](/docs/en/settings-reference#syncclaudeaiplugins), [`syncClaudeAiSkills`](/docs/en/settings-reference#syncclaudeaiskills) | [`plugin_installed`](#plugin-installed-event), [`plugin_loaded`](#plugin-loaded-event) |
| [WebFetch](/docs/en/permissions#webfetch) | [`permissions.deny`](/docs/en/settings-reference#permissions-deny), [`allowManagedPermissionRulesOnly`](/docs/en/settings-reference#allowmanagedpermissionrulesonly) | `tool_decision`, `tool_result` |
| Tools that upload to claude.ai, such as Artifact | `permissions.deny`, [`enableArtifact`](/docs/en/settings-reference#enableartifact) | `tool_decision`, `tool_result` |
| Remote Control | [`disableRemoteControl`](/docs/en/settings-reference#disableremotecontrol) | No dedicated event |
| Local transcript retention | [`cleanupPeriodDays`](/docs/en/settings-reference#cleanupperioddays) | [`retention_sweep`](#retention-sweep-event) |

The `allowedHttpHookUrls`, `managed-mcp.json`, and hook event entries need more than the table shows:

* **`allowedHttpHookUrls`**: entries merge across settings files, so a developer can add to an empty managed list. `allowManagedHooksOnly` decides which hooks run
* **`managed-mcp.json`**: to turn MCP off, see [Disable MCP entirely](/docs/en/managed-mcp#disable-mcp-entirely). To confirm Claude Code reads the file, see [Validate the configuration](/docs/en/managed-mcp#validate-the-configuration)
* **Hook events**: `hook_execution_start` and `hook_execution_complete` cover the [listed hook events](#hook-execution-start-event). `OTEL_LOG_TOOL_DETAILS=1` on its own doesn't record an HTTP hook's URL. The hook configuration appears only in `hook_definitions`, which also needs detailed beta tracing

`OTEL_LOG_TOOL_DETAILS=1` adds command strings, server and tool names, and tool input to these events. That detail can contain the same sensitive content as the session itself, so enable it only when your collector is approved to hold that content.

### Check the retention sweep

To give every machine the same retention period, set [`cleanupPeriodDays`](/docs/en/settings-reference#cleanupperioddays) in [managed settings](/docs/en/managed-settings). To check that machines run the sweep with that value, collect the [`retention_sweep`](#retention-sweep-event) event. `period_days` and the counters are strings, so cast them to numbers before you compare them.

| What a machine reports | What it means |
| - | - |
| `result` is `"skipped"` | Claude Code paused the sweep. `skip_reason` gives the cause |
| `used_default` is `"true"`, or `period_days` differs from your managed value | The machine isn't applying your managed `cleanupPeriodDays` |
| `error_count` is above zero | The sweep hit errors while it listed or deleted files, so data past the retention period can remain |
| `files_past_cutoff` is above zero | The sweep failed to delete files past the retention period, or it found stale synced skills and plugins folders. Read it with `error_count` |
| No event | Not a failure on its own |

A machine that works as intended can go without an event for reasons such as these:

* **Nobody starts Claude Code**: no sweep runs, and the machine keeps its data until the next launch
* **A session stays open**: Claude Code runs the sweep at most once per session
* **A session ends early**: a sweep that hasn't finished when the session exits emits nothing, and neither does one that stops on an unexpected error

The sweep doesn't cover every path. [Kept until you delete them](/docs/en/claude-directory#kept-until-you-delete-them) lists what stays, and [Clear local data](/docs/en/claude-directory#clear-local-data) shows how to remove it.

### Send events to a SIEM

For sessions that export to the [Enterprise Admin Console's collector](#administrator-configuration), skip these steps and forward events to your SIEM from that collector.

Point `OTEL_EXPORTER_OTLP_LOGS_ENDPOINT` at your SIEM's OTLP receiver, or at an OpenTelemetry Collector that forwards to your SIEM's native ingest API. The following managed-settings example exports events only, with full tool detail enabled for MCP and Bash auditing:

```json theme={null}
{
  "env": {
    "CLAUDE_CODE_ENABLE_TELEMETRY": "1",
    "OTEL_LOGS_EXPORTER": "otlp",
    "OTEL_LOG_TOOL_DETAILS": "1",
    "OTEL_EXPORTER_OTLP_LOGS_PROTOCOL": "http/protobuf",
    "OTEL_EXPORTER_OTLP_LOGS_ENDPOINT": "https://siem.example.com:4318/v1/logs",
    "OTEL_EXPORTER_OTLP_HEADERS": "Authorization=Bearer your-siem-token"
  }
}
```

To confirm events arrive, submit a prompt in a session running under this configuration and check your SIEM for the `claude_code.user_prompt` event. If nothing arrives, start Claude Code with `claude --debug-file <path>` and check that log for `[3P telemetry]` export errors.

## Service information

Claude Code exports metrics and events with these resource attributes:

* `service.name`: `claude-code` by default for terminal sessions. Local, SSH, and WSL sessions from the Code tab in the [Claude Desktop app](/docs/en/desktop) report `claude-code-desktop` by default.
* `service.version`: Claude Code version. Local Code tab sessions report the Desktop app version by default.
* `os.type`: Operating system type (for example, `linux`, `darwin`, `windows`)
* `os.version`: Operating system version string
* `host.arch`: Host architecture (for example, `amd64`, `arm64`)
* `host.name`, `host.id`: The machine's name and ID, off by default. See [Identify the machine a session ran on](#identify-the-machine-a-session-ran-on).
* `wsl.version`: WSL version number (only present when running on Windows Subsystem for Linux)
* Meter Name: `com.anthropic.claude_code`

If your collector pipelines or dashboards filter on `service.name = claude-code`, add `claude-code-desktop` to the filter to also capture telemetry from Code tab sessions.

## ROI measurement resources

For a comprehensive guide on measuring return on investment for Claude Code, including telemetry setup, cost analysis, productivity metrics, and automated reporting, see the [Claude Code ROI Measurement Guide](https://github.com/anthropics/claude-code-monitoring-guide). This repository provides ready-to-use Docker Compose configurations, Prometheus and OpenTelemetry setups, and templates for generating productivity reports integrated with tools like Linear.

## Security and privacy

* OpenTelemetry export to your backend is opt-in and requires explicit configuration. For Anthropic's separate operational telemetry and how to disable it, see [Data usage](/docs/en/data-usage#telemetry-services)
* By default, raw file contents and code snippets aren't included in metrics or events. If you set a variable such as `OTEL_LOG_TOOL_DETAILS` or `OTEL_LOG_RAW_API_BODIES`, events can include them. Trace spans are a separate data path: see the `OTEL_LOG_TOOL_CONTENT` bullet below
* When authenticated via OAuth, `user.email` is included in telemetry attributes, sent only to the OTel endpoint you configure, never to Anthropic. If this is a concern for your organization, work with your telemetry backend to filter or redact this field
* User prompt content is not collected by default. Only prompt length is recorded. To include prompt content, set `OTEL_LOG_USER_PROMPTS=1`. When enabled:
  * `user_prompt` events carry the prompt text in two attributes, `prompt` and [`prompt_text`](#user-prompt-event). If you drop or mask the event's prompt text by attribute name in your collector, name both attributes in the rule

    This OpenTelemetry Collector `attributes` processor deletes both attributes in the pipelines that list it:

    ```yaml theme={null}
    processors:
      attributes/drop-prompt-text:
        actions:
          - key: prompt
            action: delete
          - key: prompt_text
            action: delete
    ```

  * With [tracing](#traces-beta) on, the `claude_code.interaction` span carries the prompt text in its `user_prompt` attribute

  * Under detailed beta tracing, spans also carry the new user messages, tool results, and system reminders sent with each request, system prompt text, and model output. [Content attributes under detailed beta tracing](#new-context-gates) lists each attribute. The `claude_code.system_prompt` event carries the complete system prompt
* Assistant response text is not collected by default. Only response length is recorded. To include response text, set `OTEL_LOG_ASSISTANT_RESPONSES=1`. Like all OpenTelemetry data from Claude Code, the response text is sent only to the OTel endpoint you configure, never to Anthropic. When this variable is unset, `OTEL_LOG_USER_PROMPTS` is used as a fallback, so set `OTEL_LOG_ASSISTANT_RESPONSES=0` if you want prompt content without response content in events. Under detailed beta tracing, the `claude_code.llm_request` span still carries model output in [`response.model_output`](#new-context-gates), which follows `OTEL_LOG_USER_PROMPTS` rather than this variable
* Tool input arguments and parameters are not logged by default. To include them, set `OTEL_LOG_TOOL_DETAILS=1`. In sessions Claude Desktop owns, tool events [name its in-process servers and their tools](#tool-decision-event) even with the flag off.

  This data is sent only to the OTEL endpoint you configure, never to Anthropic. Arguments may still contain sensitive values, so configure your telemetry backend to filter or redact these attributes as needed. When enabled:

  * `tool_result` and `tool_decision` events include a `tool_parameters` attribute with Bash commands, MCP server and tool names, and skill names. Fields such as `full_command` are emitted untruncated
  * `tool_result` events additionally include a `tool_input` attribute with file paths, URLs, search patterns, and other arguments. Individual values over 512 characters are truncated and the total is bounded to \~4 K characters
  * `user_prompt` events include the verbatim `command_name` for custom, plugin, and MCP commands
  * The [cost and token counters](#cost-counter) and the `api_request`, `api_error`, and `api_refusal` events carry the agent, skill, plugin, and MCP server and tool names they otherwise hide
  * The `claude_code.tool` span carries input-derived attributes such as `file_path`. Under detailed beta tracing it also carries a [`tool_input`](#new-context-gates) attribute
* As an exception to the default for tool arguments, the [mobile simulator action event](#mobile-simulator-action-event) includes some arguments whether or not you set `OTEL_LOG_TOOL_DETAILS`. Examples are a URL's host and path in `sdk_host.url` and an app's bundle identifier in `sdk_host.bundle_id`. Configure your telemetry backend to filter or redact these attributes as needed
* Tool content is not logged in trace spans by default. To include it, set `OTEL_LOG_TOOL_CONTENT=1`. Claude Code then adds a [`tool.output` span event](#tool-output-span-event) to the `claude_code.tool` span. The event can contain raw file contents, Bash command output, and results from MCP tools, WebFetch, and WebSearch. Each attribute is truncated at the content limit (60 KB by default).

  Tool content also reaches spans through [`new_context`, whose gate differs per span](#new-context-gates). Configure your telemetry backend to filter or redact these attributes as needed
* Raw Anthropic Messages API request and response bodies aren't logged by default. To include them, set `OTEL_LOG_RAW_API_BODIES` in your shell, user settings, or managed settings. It's ignored in [project and local settings](/docs/en/settings-reference#variables-claude-code-ignores-in-env).

  The bodies can contain the full conversation history, including the system prompt, every prior user and assistant turn, and tool results. Enabling this implies consent to everything the other `OTEL_LOG_*` content flags would reveal. Claude Code always redacts Claude's extended-thinking content from these bodies, regardless of other settings. The value you set determines how Claude Code delivers the bodies:

  * With `=1`, Claude Code emits `api_request_body` and `api_response_body` log events. The events' `body` attribute carries the JSON-serialized payload, truncated at the content limit (60 KB by default)
  * With `=file:<dir>`, Claude Code writes untruncated bodies to `.request.json` and `.response.json` files under that directory, and the events carry a `body_ref` path instead of the inline body. Ship the directory with a log collector or sidecar rather than through the telemetry stream.

    For each response it logs, Claude Code also appends one line to `index.jsonl` in that directory. The line doesn't hold message content, and the [API response body event](#api-response-body-event) section lists its fields
* In [Code Mode](/docs/en/code-mode#trace-calls-from-code), review `OTEL_LOG_TOOL_CONTENT` and `OTEL_LOG_TOOL_DETAILS` separately from raw bodies. With either set, your backend can receive output that code read but didn't return to Claude, which the bodies can lack
* The machine's name and ID aren't included by default. To include them as `host.name` and `host.id`, set [`OTEL_RESOURCE_INCLUDE_HOST=1`](#identify-the-machine-a-session-ran-on). A host name often contains a person's name, and `host.id` is a lasting identifier for the machine. If you set the variable in managed settings, tell the people who use those machines, because Claude Code shows them no notice.

## Monitor Claude Code on Amazon Bedrock

For detailed Claude Code usage monitoring guidance for Amazon Bedrock, see [Claude Code Monitoring Implementation (Amazon Bedrock)](https://github.com/aws-solutions-library-samples/guidance-for-claude-code-with-amazon-bedrock/blob/main/assets/docs/MONITORING.md).