# Enterprise network configuration
Source: https://code.claude.com/docs/en/network-config

Configure Claude Code for enterprise environments with proxy servers, custom Certificate Authorities (CA), and mutual Transport Layer Security (mTLS) authentication.

Claude Code supports various enterprise network and security configurations through environment variables.

Set these environment variables before you launch Claude Code. Variables exported in your shell are read once at startup, so a running session doesn't pick up later changes to your shell environment.

> [!NOTE]
>
> You can also set these variables in [`settings.json`](/docs/en/settings), with [limits in cloud and Desktop sessions](#network-variables-in-cloud-and-claude-desktop-sessions).

When you [sign in to a remote MCP server](/docs/en/mcp#authenticate-with-remote-mcp-servers), Claude Code applies your [proxy](#proxy-configuration), [CA](#custom-ca-certificates), and [client certificate](#mtls-authentication) variables to the sign-in requests it sends. For [`claude mcp login`](/docs/en/mcp#authenticate-from-the-command-line), set the variables in your shell, `~/.claude/settings.json`, or a [managed settings file](/docs/en/managed-settings#deploy-a-managed-settings-file), not in project or local settings.

## Proxy configuration

To check that your proxy or gateway works with Anthropic's TLS certificates, see [Test for P-384 support](https://platform.claude.com/docs/en/api/errors#test-for-p-384-support).

### Environment variables

Claude Code respects standard proxy environment variables.

```bash theme={null}
# HTTPS proxy (recommended)
export HTTPS_PROXY=https://proxy.example.com:8080

# HTTP proxy (if HTTPS not available)
export HTTP_PROXY=http://proxy.example.com:8080

# Bypass proxy for specific requests - space-separated format
export NO_PROXY="localhost 192.168.1.1 example.com .example.com"
# Bypass proxy for specific requests - comma-separated format
export NO_PROXY="localhost,192.168.1.1,example.com,.example.com"
# Bypass proxy for all requests
export NO_PROXY="*"
```

Lowercase variants also work, and Claude Code uses the first one that's set in the order `https_proxy`, `HTTPS_PROXY`, `http_proxy`, `HTTP_PROXY`.

Claude Code never sends its WebSocket connections to `localhost`, `::1`, or `127.0.0.0/8` through the proxy, so you don't need a loopback entry in `NO_PROXY` for them.

> [!NOTE]
>
> Claude Code does not support SOCKS proxies.

To send gRPC [telemetry](/docs/en/monitoring-usage) through a proxy that accepts `http://` connections, also set these lowercase variables, because on macOS and Linux the gRPC exporter ignores the uppercase ones:

* `https_proxy`: your proxy's `http://` URL, which Claude Code's other requests then use too
* `no_proxy`: every host in your `NO_PROXY` list, separated by commas, with no spaces, ports, or `*`

### Basic authentication

If your proxy requires basic authentication, include credentials in the proxy URL:

```bash theme={null}
export HTTPS_PROXY=http://username:password@proxy.example.com:8080
```

> [!WARNING]
>
> Avoid hardcoding passwords in scripts. Use environment variables or secure credential storage instead.

For proxies requiring advanced authentication (NTLM, Kerberos, etc.), consider using an [LLM gateway](/docs/en/llm-gateway) service that supports your authentication method.

### Set a proxy or `NO_PROXY` for Claude Desktop local sessions

To set proxy variables for your organization's [local Code tab sessions](/docs/en/desktop#environment-configuration), add them to the `env` block of Claude Code's managed settings [deployed through MDM or as a file](/docs/en/managed-settings#where-each-mechanism-stores-the-policy). Developers need Claude Desktop v1.44121.0 or later.

> [!WARNING]
>
> If a computer has no Claude Code managed settings yet, also set the [`parentSettingsBehavior`](/docs/en/settings-reference#parentsettingsbehavior) key to `"merge"`, so [the policy that Desktop passes to sessions](/docs/en/managed-settings#let-an-embedding-host-add-policy) still applies.
>
> On Windows, if you create a managed settings file, developers also lose WSL sessions until you [allow them](/docs/en/admin-setup#wsl-sessions-in-claude-code-desktop).

By default, Desktop reads its own proxy settings, such as the operating system's or a proxy auto-config (PAC) file. Desktop passes one address to local sessions: the HTTP or HTTPS proxy, if any, for the host that they send model requests to. Claude Code's requests to hosts outside the `NO_PROXY` list go through that proxy, but [gRPC telemetry](#environment-variables) can connect directly.

To change the proxy settings that Desktop passes, deploy one of these sets of variables:

* **To bypass that proxy for some hosts**: `NO_PROXY` alone
* **To change the proxy address**: `HTTPS_PROXY`, `HTTP_PROXY`, and `NO_PROXY`

In the `NO_PROXY` variable, list every host that must bypass the proxy, such as the ones that your PAC file sends direct. If you deploy a proxy address, keep `localhost`, `127.0.0.1`, `::1`, and `.local` so that local requests, such as to an MCP server at `http://localhost`, bypass the proxy.

This example changes the proxy address and lets requests to `git.example.com` bypass it:

```json theme={null}
{
  "env": {
    "HTTPS_PROXY": "http://proxy.example.com:8080",
    "HTTP_PROXY": "http://proxy.example.com:8080",
    "NO_PROXY": "localhost,127.0.0.1,::1,.local,git.example.com"
  }
}
```

To apply a change, have developers quit and reopen Claude Desktop, then start a new local session.

To confirm that Desktop read your variables, search the `main.log` file in [a zip file of Desktop's logs](/docs/en/desktop-ssh-troubleshooting#get-claude-desktops-logs) for `env from Claude Code managed settings`. That log line lists your variables' names after the word `set`. If you don't find the line, check [Desktop's version](/docs/en/desktop#check-your-version) and that [your policy reached the computer](/docs/en/managed-settings#check-that-a-policy-is-in-force).

## CA certificate store

By default, Claude Code trusts both its bundled Mozilla CA certificates and your operating system's certificate store. If you connect through a TLS-inspection proxy, install its root certificate in the OS trust store.

`CLAUDE_CODE_CERT_STORE` accepts a comma-separated list of sources. Recognized values are `bundled` for the Mozilla CA set shipped with Claude Code and `system` for the operating system trust store. The default is `bundled,system`.

To trust only the bundled Mozilla CA set:

```bash theme={null}
export CLAUDE_CODE_CERT_STORE=bundled
```

To trust the OS certificate store instead of the bundled set:

```bash theme={null}
export CLAUDE_CODE_CERT_STORE=system
```

Claude Code uses the bundled set if the OS store has no usable certificates at all.

> [!NOTE]
>
> For terminal sessions, you can also set `CLAUDE_CODE_CERT_STORE` in the `env` block of `~/.claude/settings.json`.

## Custom CA certificates

If your environment uses a custom CA, configure Claude Code to trust it directly:

```bash theme={null}
export NODE_EXTRA_CA_CERTS=/path/to/ca-cert.pem
```

If you see either of these warnings, Claude Code couldn't load the `NODE_EXTRA_CA_CERTS` file as a whole, and connections that need a certificate it skipped can fail:

* `Claude Code used only the certificates that it could read in full from the NODE_EXTRA_CA_CERTS file`
* `Claude Code ignored all of the NODE_EXTRA_CA_CERTS file: it holds no certificate that Claude Code can read`

The full text of each warning says how to fix the file. A skipped certificate that's also in the [CA certificate store](#ca-certificate-store) still works.

## mTLS authentication

For enterprise environments requiring client certificate authentication:

```bash theme={null}
# Client certificate for authentication
export CLAUDE_CODE_CLIENT_CERT=/path/to/client-cert.pem

# Client private key
export CLAUDE_CODE_CLIENT_KEY=/path/to/client-key.pem

# Optional: Passphrase for encrypted private key
export CLAUDE_CODE_CLIENT_KEY_PASSPHRASE="your-passphrase"
```

Claude Code reads the certificate and key files at startup and re-reads them each time it applies settings, such as when your organization changes the `env` block in [managed settings](/docs/en/server-managed-settings) mid-session.

To rotate the certificate and key, replace the files at the same paths. Claude Code picks up the replacement in a running session without a restart. When an API request fails with a connection-level error, such as a connection reset or a TLS handshake error, it re-reads both files and retries the request with the new pair. Before v2.1.232, Claude Code didn't re-read on connection errors, so it kept the pair it had already loaded until it next applied settings or you restarted.

Claude Code re-reads the files in response to failed requests, not by watching them for changes:

* **Timing**: Claude Code does nothing at the moment you replace the files. It presents the new pair on the retry after a qualifying failure, or on the next request after it applies settings, whichever comes first.
* **Gateway rejections**: if your gateway refuses the old certificate by resetting the connection or rejecting the TLS handshake, Claude Code re-reads the certificate and key files. If requests keep failing with an HTTP error after you replace the files, restart Claude Code to load the new certificate and key.
* **Half-written rotations**: when Claude Code re-reads while your rotation is mid-write, such as reading a certificate and key that don't match each other, it keeps the previous pair and re-reads on the next failure.
* **OTLP telemetry exporters**: Claude Code keeps the certificate the [exporters](/docs/en/monitoring-usage#mtls-authentication) loaded at first use, so restart Claude Code for a rotated certificate to reach your telemetry collector.
* **Turn the reload off**: set [`CLAUDE_CODE_DISABLE_MTLS_RELOAD_ON_STALE_CONNECTION=1`](/docs/en/env-vars#variables) to turn off the connection-error re-read. Claude Code then picks up rotated files only when it next applies settings or at the next startup.

To confirm Claude Code picked up a rotation, [start the session with debug logging](#verify-your-configuration) and look for `Stale connection — reloaded rotated mTLS client material` in the log. Claude Code doesn't log this line when it picks up the rotation while applying settings instead, so a missing line alone doesn't mean the rotation failed.

Replace the files before the current pair expires so Claude Code doesn't load an already-expired pair at the next startup.

## Network variables in cloud and Claude Desktop sessions

Wherever you start an Anthropic-hosted [cloud session](/docs/en/claude-code-on-the-web), Claude Code ignores the [proxy variables](#environment-variables) and the following variables when they come from a settings file `env` block:

* `CLAUDE_CODE_CLIENT_CERT`
* `CLAUDE_CODE_CLIENT_KEY`
* `CLAUDE_CODE_CLIENT_KEY_PASSPHRASE`
* `NODE_EXTRA_CA_CERTS`
* `NODE_TLS_REJECT_UNAUTHORIZED`
* `CLAUDE_CODE_OAUTH_SCOPES`

In [Claude Desktop](/docs/en/desktop), set the [proxy variables](#environment-variables) and the listed `CLAUDE_CODE_CLIENT_*` and `NODE_*` TLS variables in the settings for your session type:

* **Local, SSH, or WSL Code tab session signed in through claude.ai**: any settings file
* **Code tab on a [third-party provider](/docs/en/third-party-integrations)**: [managed settings](/docs/en/managed-settings) or `~/.claude/settings.json`, with Claude Code v2.1.217 or later
* **Cowork on your machine**: [managed settings](/docs/en/managed-settings#where-and-when-a-policy-applies), with Claude Code v2.1.217 or later

When the environment that Desktop starts a session with already sets a proxy or TLS variable, Claude Code [can ignore the variable's value in any settings file](/docs/en/settings-reference#how-env-values-interact-with-your-shell). To use your own proxy or certificate value in a local session, [add it to a saved local environment](/docs/en/desktop#set-environment-variables-for-local-sessions).

> [!NOTE]
>
> If your organization [deploys a proxy variable](#set-a-proxy-or-no_proxy-for-claude-desktop-local-sessions) that you also add to a saved local environment, local sessions use your organization's value.

When the app manages the provider connection, such as for a third-party provider or Cowork on your machine, Claude Code ignores the proxy and TLS variables in repository settings.

> [!NOTE]
>
> Before you deploy managed settings, check [how to keep the restrictions Claude Desktop passes to its sessions](/docs/en/managed-settings#let-an-embedding-host-add-policy).

## Verify your configuration

You usually find out about a wrong proxy address or a bad certificate path from a [connection or certificate error](/docs/en/errors#network-and-connection-errors) on a later request. When Claude Code can't parse a proxy URL from your shell or `~/.claude/settings.json`, it stops launch with an error naming the variable to fix.

With Claude Code v2.1.327 or later, some starts go ahead on an `HTTPS_PROXY` value that lacks `http://`, where neither standard input nor standard output is a terminal. That is so when Claude Desktop, an SDK, or cron starts Claude Code. Write the proxy value as a complete URL, such as `http://proxy.example.com:8080`, even if a plain `host:port` works in some of your sessions.

To confirm your configuration loaded before you send a request, start Claude Code with debug logging:

```bash theme={null}
claude --debug
```

Debug output goes to `~/.claude/debug/<session-id>.txt` rather than the terminal, or to a path you set with `--debug-file <path>`. In the log, look for the lines that confirm each file loaded:

```text theme={null}
CA certs: Appended extra certificates from NODE_EXTRA_CA_CERTS (/etc/ssl/certs/corp-ca.pem)
mTLS: Loaded client certificate from CLAUDE_CODE_CLIENT_CERT
mTLS: Loaded client key from CLAUDE_CODE_CLIENT_KEY
```

If Claude Code can't read one of these files, the log shows a `Failed to read` or `Failed to load` line with the reason instead.

You can also run `/status` in an interactive session and check these rows:

* **Proxy**: shows the active proxy URL, and marks a value it can't parse as invalid and ignored.
* **mTLS client cert** and **mTLS client key**: appear only when the files loaded, so a missing row means the load failed and the debug log has the reason.
* **Additional CA cert(s)**: shows the `NODE_EXTRA_CA_CERTS` path without checking that the file loaded, so confirm this one in the debug log.

## Apply network settings to background agents

[Background agents](/docs/en/agent-view) don't run inside the terminal that dispatched them. A per-user supervisor process starts on demand, outlives your shell, and hosts every `claude agents`, `--bg`, and `/background` session. See [How background sessions are hosted](/docs/en/agent-view#how-background-sessions-are-hosted). This changes how the configuration on this page reaches those sessions.

### Set network variables in settings, not the shell

The supervisor is one process shared by every terminal. It inherits the environment of whichever shell starts it first. If you export a proxy, CA path, or mTLS variable only in your shell, it reaches background agents when that shell happened to cold-start the supervisor, and silently doesn't when a different shell did.

Put the same variables in the `env` block of `~/.claude/settings.json` or [managed settings](/docs/en/settings) instead. Every variable on this page can be set there, and settings are the only configuration that reaches every background session on every machine.

### Configure a corporate launcher as a setting

Some organizations require every Claude Code process to start through a corporate launcher that applies sandboxing, network controls, or credential injection. The supervisor and its workers start Claude Code from a fixed path rather than by looking up `claude` on `PATH`, so every background agent bypasses a wrapper you place earlier on `PATH`.

Set the [`processWrapper`](/docs/en/settings-reference#processwrapper) setting to prefix the supervisor, its workers, and the other background processes listed under [What the launcher covers](/docs/en/corporate-launcher#what-the-launcher-covers) with your launcher. The equivalent [`CLAUDE_CODE_PROCESS_WRAPPER`](/docs/en/env-vars) environment variable takes precedence when both are set, and it is subject to the same rule: deliver it through managed settings or `~/.claude/settings.json`, not a shell export. [Run Claude Code behind a corporate launcher](/docs/en/corporate-launcher) covers the contract the launcher must satisfy, what it does and doesn't reach, and how to roll it out.

> [!NOTE]
>
> An already-running supervisor keeps the launch configuration it started with. After deploying the launcher setting, run [`claude daemon stop --any`](/docs/en/agent-view#the-supervisor-process) so the next `claude agents` or `--bg` starts a supervisor that honors it.

## Streaming idle watchdogs

Claude Code runs four independent timers that abort a streaming model response when it goes quiet, so a dead connection fails instead of hanging.

The following table shows which connections each timer covers and how long it waits by default. For the first-byte deadline, the default is the [first attempt's wait](/docs/en/errors#no-response-from-api).

| Timer | Aborts when | Runs on | Default timeout |
| :- | :- | :- | :- |
| First-byte deadline | No response headers arrive after Claude Code sends the request | Direct Anthropic API and [Claude Platform on AWS](/docs/en/claude-platform-on-aws), including through an HTTPS proxy, but not when `ANTHROPIC_BASE_URL` or `ANTHROPIC_AWS_BASE_URL` routes them through a [gateway](/docs/en/gateways). Opt-in for a [Claude apps gateway session](/docs/en/claude-apps-gateway-deploy#retry-an-unanswered-request-sooner-with-the-first-byte-deadline), and on Amazon Bedrock with `CLAUDE_ENABLE_BYTE_WATCHDOG_BEDROCK=1`; doesn't run on Google Cloud's Agent Platform or Microsoft Foundry | 180 seconds on the direct Anthropic API and 300 seconds on Claude Platform on AWS or Amazon Bedrock, plus one second per 32KB of request body |
| Event-level watchdog | No response events parse. Where the byte-level watchdog runs on a connection other than Amazon Bedrock, arriving bytes, including keep-alive pings, also reset this watchdog, for a limited time without a parsed event. That time is about five minutes when bytes arrive at least every 10 seconds. On a Claude apps gateway's 15-second pings it is about 7.5 minutes, so a pings-only stream ends after about 12.5 minutes at the default timeout. | Every provider | 300 seconds |
| Byte-level watchdog | No bytes arrive on the wire, including SSE keep-alive pings | Direct Anthropic API, [Claude Platform on AWS](/docs/en/claude-platform-on-aws), and [gateway](/docs/en/gateways) connections, including a custom `ANTHROPIC_BASE_URL`. Opt-in on Amazon Bedrock `vnd.amazon.eventstream` responses with `CLAUDE_ENABLE_BYTE_WATCHDOG_BEDROCK=1`; doesn't run on Google Cloud's Agent Platform or Microsoft Foundry | 180 seconds on the direct Anthropic API. 300 seconds on Claude Platform on AWS, on Amazon Bedrock, in a [Claude apps gateway](/docs/en/claude-apps-gateway) session, and through a custom `ANTHROPIC_BASE_URL` |
| Body idle timeout | No bytes arrive, counting the wait for response headers | Providers other than the direct Anthropic API, Claude Platform on AWS, and Amazon Bedrock with `CLAUDE_ENABLE_BYTE_WATCHDOG_BEDROCK=1` set, unless [`API_FORCE_IDLE_TIMEOUT`](/docs/en/env-vars) changes that | 5 minutes |

Configure the timers with these variables, each detailed in the [environment variables reference](/docs/en/env-vars):

* `CLAUDE_ENABLE_STREAM_WATCHDOG` and `CLAUDE_ENABLE_BYTE_WATCHDOG` force the corresponding watchdog on with `1` or off with `0`, within the connections the table lists; neither variable extends a watchdog to a connection type it doesn't cover. `CLAUDE_ENABLE_BYTE_WATCHDOG` set to `0` also turns off the first-byte deadline.
* `CLAUDE_STREAM_IDLE_TIMEOUT_MS` sets both watchdogs' timeout. Claude Code raises values below 5 minutes to 5 minutes, and caps the value at 30 minutes for the byte-level watchdog. Set more than 5 minutes to also lengthen the body idle timeout, up to 30 minutes, on v2.1.328 or later.
* `CLAUDE_BYTE_STREAM_IDLE_TIMEOUT_MS` sets the byte-level watchdog's timeout without changing the event-level watchdog's, clamped to between 10 seconds and 30 minutes, and takes precedence over `CLAUDE_STREAM_IDLE_TIMEOUT_MS` for that watchdog.
* The `CLAUDE_STREAM_FIRST_BYTE_TIMEOUT_MS` variable sets the first-byte deadline. In a Claude apps gateway session, set it to [turn the deadline on](/docs/en/claude-apps-gateway-deploy#retry-an-unanswered-request-sooner-with-the-first-byte-deadline). If you leave the variable unset on another connection where the deadline runs, `CLAUDE_STREAM_IDLE_TIMEOUT_MS` and `CLAUDE_BYTE_STREAM_IDLE_TIMEOUT_MS` change the deadline too. For the limits on the value and the retry's wait, see [No response from API](/docs/en/errors#no-response-from-api).
* `API_TIMEOUT_MS` limits the wait for response headers, not how long a response streams after them. Where the first-byte deadline doesn't run, set `API_TIMEOUT_MS` to a positive value under `300000` to retry an unanswered request in less than 5 minutes. Keep `API_TIMEOUT_MS` above the longest wait for headers, and the longest [non-streaming request](/docs/en/errors#streaming-response-ended-before-any-complete-data-was-received), that you expect: a request that needs longer times out again on each retry.
* `API_FORCE_IDLE_TIMEOUT` set to `0` turns the body idle timeout off, and set to `1` turns it on for every provider. The watchdogs run independently of it, so to let a stream pause longer than their thresholds, also raise or disable them.

## Network access requirements

Claude Code requires access to the following URLs. Allowlist these in your proxy configuration and firewall rules, especially in containerized or restricted network environments. The first-run setup connectivity check points here when it can't reach `api.anthropic.com` or `platform.claude.com`; see [Unable to connect to Anthropic services](/docs/en/errors#unable-to-connect-to-anthropic-services) for the check's messages and recovery steps.

| URL | Required for |
| - | - |
| `api.anthropic.com` | Claude API requests, including the WebFetch [domain safety check](/docs/en/data-usage#webfetch-domain-safety-check), feature flag fetches, and telemetry event logging. If your proxy allows or inspects model requests by URL path, match the `/v1/messages` prefix, because Claude Code can also send them to paths under `/v1/messages/` |
| `claude.ai` | claude.ai account authentication |
| `claude.com` | claude.ai account sign-in opens a `claude.com` page in the browser, which redirects to `claude.ai`; pre-approved WebFetch documentation lookups also reach this host from the CLI |
| `assets-proxy.anthropic.com` | Scripts for the claude.ai page where you authorize Claude Code in your browser. If a proxy blocks this host, claude.ai account sign-in can fail with a "Couldn't finish loading" message |
| `platform.claude.com` | Anthropic Console account authentication. OAuth token exchange, refresh, and revocation also go to this host for claude.ai accounts, so both Console and claude.ai sign-ins require it |
| `sso.claude.com` | Part of the browser sign-in flow for organizations that use single sign-on (SSO). If a proxy blocks this host, those sign-ins can fail |
| `api.workos.com` | SSO sign-in, in the browser you sign in with |
| `auth.workos.com` | SSO sign-in, when the redirect URI or Assertion Consumer Service (ACS) URL in your identity provider's SSO settings for Claude is on this host |
| `setup.workos.com` | The setup pages that open in your browser when you set up or manage SSO or SCIM provisioning from claude.ai's [organization settings](https://claude.ai/admin-settings/organization) |
| `hcaptcha.com`, `*.hcaptcha.com` | The hCaptcha check that runs in the browser you sign in with, for claude.ai and Anthropic Console accounts. If a proxy blocks these hosts, the sign-in can fail with a "couldn't verify your browser" message |
| `captcha.claudeusercontent.com` | The same hCaptcha check, for claude.ai accounts. If a proxy blocks this host, the sign-in can fail |
| `challenges.cloudflare.com` | Cloudflare browser checks that claude.ai can show in your browser before a page loads, including during claude.ai account sign-in. If a proxy blocks this host, the check doesn't finish and shows "Incompatible browser extension or network configuration" |
| `mcp-proxy.anthropic.com` | [MCP connectors from claude.ai](/docs/en/mcp#use-mcp-servers-from-claude-ai), including connectors an organization administrator configures. Connector traffic routes through this proxy; connectors are enabled by default for claude.ai-authenticated users. To stop Claude Code from fetching them, set [`ENABLE_CLAUDEAI_MCP_SERVERS=false`](/docs/en/env-vars) or the [`disableClaudeAiConnectors`](/docs/en/settings-reference#disableclaudeaiconnectors) setting |
| `downloads.claude.ai` | Plugin executable downloads; native installer, native auto-updater, and update version checks |
| `storage.googleapis.com` | Plugin install counts and metadata shown in `/plugin` |
| `storage.googleapis.com` | Native installer and native auto-updater on versions prior to 2.1.116 |
| `registry.npmjs.org` | Plugin installs (fetching npm-source plugin packages and installing plugins' Node.js package dependencies), `npx`-launched MCP servers, and the package registry for npm and bun installs of Claude Code itself |
| `bridge.claudeusercontent.com` | [Claude in Chrome](/docs/en/chrome) extension WebSocket bridge |
| `*.frame.claudeusercontent.com` | [Artifact](/docs/en/artifacts) content reads. The CLI fetches an artifact's files from this host when Claude opens one. You need it only when the Artifact tool is [available](/docs/en/artifacts#availability) for your account. To turn the tool off and drop this requirement, set [`"enableArtifact": false`](/docs/en/settings-reference#enableartifact) or [`CLAUDE_CODE_DISABLE_ARTIFACT=1`](/docs/en/env-vars) |
| `github.com` | Cloning GitHub-hosted [plugin marketplaces](/docs/en/plugins/overview) and plugins, including the official Anthropic marketplace, over HTTPS or SSH. To clone GitHub `owner/repo` sources over HTTPS only, set [`CLAUDE_CODE_PLUGIN_PREFER_HTTPS=1`](/docs/en/env-vars) |
| `api.github.com` | [PR review status](/docs/en/interactive-mode#pr-review-status) and auto mode's [repository visibility](/docs/en/auto-mode-config#define-trusted-infrastructure) check for `github.com` repositories. Optional: if you block this host, Claude Code runs without these checks |
| `raw.githubusercontent.com` | Changelog feed for [`/release-notes`](/docs/en/commands). In interactive sessions, Claude Code also fetches it in the background at startup when its cached changelog doesn't yet cover the running version, such as the first start after an update; non-interactive and cloud sessions never fetch it |
| `*-review.googlesource.com` | Gerrit change lookup on `googlesource.com` checkouts. When a Claude Desktop Code tab session starts or resumes on a [trusted](/docs/en/permissions#project-allow-rules-and-workspace-trust) checkout whose `origin` is a `googlesource.com` host, Claude Code asks that host's `-review` server anonymously for the open change matching HEAD's `Change-Id`, once per start or resume. Other session types skip the lookup, and no other Gerrit host is contacted. Optional: disable with [`CLAUDE_CODE_DISABLE_NONESSENTIAL_TRAFFIC`](/docs/en/env-vars) |
| `http-intake.logs.us5.datadoghq.com` | Operational telemetry events, sent only when the CLI uses the Anthropic API or an [LLM gateway](/docs/en/llm-gateway) at `ANTHROPIC_BASE_URL`. Not sent when you configure the CLI for Amazon Bedrock, Google Cloud's Agent Platform, or Microsoft Foundry. Optional: disable with [`DISABLE_TELEMETRY`](/docs/en/data-usage#telemetry-services) or `DO_NOT_TRACK` |
| `browser-intake-us5-datadoghq.com` | Operational error reports, sent when the CLI uses the Anthropic API directly and a server-side rollout gate enables them. Optional: disable with `DISABLE_ERROR_REPORTING` or `DISABLE_TELEMETRY`; see [Telemetry services](/docs/en/data-usage#telemetry-services) |
| `formulae.brew.sh` | Update version checks on Homebrew installs. Other install methods don't contact this host |
| `code.claude.com` | Claude Code documentation lookups by the built-in claude-code-guide agent and pre-approved WebFetch requests. Blocking this host only affects documentation lookups |

If you install Claude Code through npm or manage your own binary distribution, end users don't need the native installer and auto-updater uses of `downloads.claude.ai`, but npm and bun installs need their package registry, `registry.npmjs.org`, unless your organization mirrors it. The other uses in the table apply regardless of install method.

The two Datadog intake hosts carry only optional operational telemetry, and setting [`CLAUDE_CODE_DISABLE_NONESSENTIAL_TRAFFIC`](/docs/en/env-vars) disables both. Sessions on third-party providers never send to these hosts, even when a platform sets [`CLAUDE_CODE_PROVIDER_MANAGED_BY_HOST`](/docs/en/env-vars) and telemetry metrics default on. See [Telemetry services](/docs/en/data-usage#telemetry-services) for everything Claude Code sends and how to disable it before finalizing your allowlist.

### Cloud provider and LLM gateway routing

When using [Amazon Bedrock](/docs/en/amazon-bedrock), [Google Cloud's Agent Platform](/docs/en/google-vertex-ai), [Microsoft Foundry](/docs/en/microsoft-foundry), or a signed-in [Claude apps gateway](/docs/en/claude-apps-gateway) session, model traffic and authentication go to your provider or gateway instead of `api.anthropic.com`, `claude.ai`, or `platform.claude.com`. The WebFetch tool still calls `api.anthropic.com` for its [domain safety check](/docs/en/data-usage#webfetch-domain-safety-check) unless you set `skipWebFetchPreflight: true` in [settings](/docs/en/settings).

If you set your provider or gateway in the Enterprise Admin Console, developers who sign in to your organization also need [these Anthropic hosts](https://claude.com/docs/third-party/claude-desktop/admin-console-claude-code#before-you-start).

If your developers use [fast mode](/docs/en/fast-mode) behind an [LLM gateway](/docs/en/llm-gateway) set with [`ANTHROPIC_BASE_URL`](/docs/en/llm-gateway-connect#set-the-base-url-and-credential), keep `api.anthropic.com` reachable through your proxy. When Claude Code sends the fast mode availability check, it goes to that host through any configured HTTP proxy, never to the gateway. For when the check isn't sent, and the variable that restores fast mode in each case, see [Use fast mode behind proxies and LLM gateways](/docs/en/fast-mode#use-fast-mode-behind-proxies-and-llm-gateways).

### Organization IP allowlists and proxy egress

If your organization has [IP allowlisting](https://support.claude.com/en/articles/13200993-restrict-access-to-claude-with-ip-allowlisting) enabled for Claude, route `bridge.claudeusercontent.com` through the same proxy egress as `claude.ai` and `api.anthropic.com`, for example by placing it in the same Zscaler app segment or Netskope steering policy. If you can't route it that way, add the egress address your proxy uses for that host to your organization's IP allowlist, but only when that address is dedicated to your organization: a shared proxy egress range also admits the proxy vendor's other customers.

Anthropic checks connections to `bridge.claudeusercontent.com` against your organization's IP allowlist using the address they arrive from. If your proxy sends traffic for that host out through an address that isn't on that allowlist, Claude Code can't connect to the [Claude in Chrome](/docs/en/chrome) extension even though the rest of Claude Code works.

### GitHub allow lists and firewalls

[Cloud sessions](/docs/en/claude-code-on-the-web) in Anthropic-hosted environments and [Code Review](/docs/en/code-review) connect to your repositories from Anthropic-managed infrastructure. For a self-hosted environment, see [Network paths](/docs/en/self-hosted-environments#network-paths).

If your GitHub Enterprise Cloud organization restricts access by IP address, enable [IP allow list inheritance for installed GitHub Apps](https://docs.github.com/en/enterprise-cloud@latest/organizations/keeping-your-organization-secure/managing-security-settings-for-your-organization/managing-allowed-ip-addresses-for-your-organization#allowing-access-by-github-apps) and also [add an allow list entry](https://docs.github.com/en/enterprise-cloud@latest/organizations/keeping-your-organization-secure/managing-security-settings-for-your-organization/managing-allowed-ip-addresses-for-your-organization#adding-an-allowed-ip-address) for Anthropic's [outbound IP addresses](https://platform.claude.com/docs/en/api/ip-addresses#outbound-ip-addresses). Inheritance covers only the requests the Claude GitHub App makes as an installation, not the requests it makes on your users' behalf. For other firewalls, see the [Anthropic API IP addresses](https://platform.claude.com/docs/en/api/ip-addresses).

#### Allow access to GitHub Enterprise Server

For self-hosted [GitHub Enterprise Server](/docs/en/github-enterprise-server) instances behind a firewall, allowlist Anthropic's [outbound IP addresses](https://platform.claude.com/docs/en/api/ip-addresses#outbound-ip-addresses) so Anthropic infrastructure can reach your GHES host to clone repositories and post review comments. If you run sessions in a [self-hosted environment](/docs/en/self-hosted-environments-deploy#configure-git), keep those addresses allowlisted, because Code Review and [hosted pre-session flows](/docs/en/github-enterprise-server#network-requirements) such as the repository picker connect from Anthropic's side.

### Desktop and claude.ai

The preceding table covers the standalone CLI. The Claude Desktop app and claude.ai in a browser load their application code and user content from Anthropic CDN hosts. These hosts include `assets-proxy.anthropic.com` and the `*.claudeusercontent.com` origins that serve [artifacts](/docs/en/artifacts) in those apps. If you allow `claude.ai` but block these CDN hosts, Claude Desktop and claude.ai can fail to load. See [network access requirements](/docs/en/desktop#network-access-requirements) on the Desktop page.

Claude Desktop and claude.ai also render some tool results inside a conversation as interactive widgets, such as the [MCP Apps](https://claude.com/docs/connectors/building/mcp-apps/getting-started) some connectors provide. Those widgets load from generated subdomains of `claudemcpcontent.com`, so allow `*.claudemcpcontent.com` with the wildcard intact. If you block it, the rest of the app keeps working, but those widgets don't load.

#### Third-party hosts for artifact fonts and libraries

An [artifact](/docs/en/artifacts) that loads a typeface from [Google Fonts](/docs/en/artifacts#improve-the-visual-design) also requests `fonts.googleapis.com` and `fonts.gstatic.com`. Both hosts are optional. If you block them, artifacts render in fallback typefaces. Block with a fast rejection rather than a silent drop so the font request fails immediately instead of delaying the page's first render.

Artifacts can also load JavaScript libraries, such as React or a charting package, from the following hosts and from no other external host:

* `cdnjs.cloudflare.com`
* `cdn.jsdelivr.net`
* `cdn.tailwindcss.com`
* `code.jquery.com`
* `unpkg.com`
* `cdn.plot.ly`

If you block those hosts, the parts of an artifact that depend on a library don't work, and unlike a blocked font, a blocked library has no fallback. Block with a fast rejection here too, so a blocked library request fails at once.

## Additional resources

* [Settings files and precedence](/docs/en/settings)
* [Environment variables reference](/docs/en/env-vars)
* [Troubleshooting guide](/docs/en/troubleshooting)