# Choose a permission mode
Source: https://code.claude.com/docs/en/permission-modes

Control whether Claude asks before acting. Switch permission modes with Shift+Tab in the CLI, the mode indicator in VS Code, or the mode selector in Desktop.

A permission mode sets which actions Claude can take in a session without asking you first. In Manual mode, Claude Code stops and asks you before most actions that edit files, run shell commands, or reach the network. In [auto mode](#eliminate-prompts-with-auto-mode), a classifier model reviews actions instead of you; [how the classifier evaluates actions](#how-the-classifier-evaluates-actions) lists which actions it reviews and which skip it.

With Claude Code v2.1.283 or later, auto mode is the built-in starting permission mode for interactive terminal and VS Code sessions. On earlier versions, it's the built-in starting permission mode only on Pro, Max, Ultra, and Team plans. [Which mode a session starts in](#which-mode-a-session-starts-in) covers the surfaces and settings that change the starting permission mode. You can also change a running session's permission mode at any time.

## Available modes

Each mode makes a different tradeoff between convenience and oversight. The table below shows what Claude can do without a permission prompt in each mode on your computer. Manual mode appears under its config value, `default`. For a cloud session, see [Switch permission modes](#switch-permission-modes).

| Mode | What runs without asking | Best for |
| :- | :- | :- |
| `default` | File reads inside your working directories and actions such as [starting a subagent](/docs/en/tools-reference#agent-tool-behavior) | Sensitive work, unfamiliar code |
| [`acceptEdits`](#auto-approve-file-edits-with-acceptedits-mode) | Reads, file edits, and common filesystem commands (`mkdir`, `touch`, `mv`, `cp`, etc.) | Iterating on code you're reviewing |
| [`plan`](#analyze-before-you-edit-with-plan-mode) | Reads, plus commands that the [auto mode](#eliminate-prompts-with-auto-mode) classifier reviews and approves | Exploring a codebase before changing it |
| [`auto`](#eliminate-prompts-with-auto-mode) | Everything, with background safety checks | Long tasks, reducing prompt fatigue |
| [`dontAsk`](#allow-only-pre-approved-tools-with-dontask-mode) | File reads inside your working directories and pre-approved tools; anything that would prompt is denied, though a [mod](/docs/en/plugins/mods/overview) you installed can still approve some of those calls | Locked-down CI and scripts |
| [`bypassPermissions`](#skip-all-checks-with-bypasspermissions-mode) | Everything, with a few exceptions | Isolated containers and VMs only |

The CLI accepts `manual` as an alias for `default` wherever you type the value, for example `claude --permission-mode manual` or `"defaultMode": "manual"`.

Each mode has its own rule for writes to [protected paths](#protected-paths). To pre-approve or block specific tools, add [permission rules](/docs/en/permissions#manage-permissions) on top of a permission mode. Deny rules also apply in `bypassPermissions`. For how rules rank against hooks and mods, including the exceptions, see [Precedence among rules, hooks, and mods](/docs/en/permissions#precedence-among-rules-hooks-and-mods).

### Actions no mode auto-approves

Claude Code doesn't auto-approve the following in any mode, including `bypassPermissions`, though in that mode you can [turn off the prompt for dangerous `rm` commands](#turn-off-the-critical-path-removal-prompt-in-bypasspermissions-mode). A [`PermissionRequest` hook](/docs/en/hooks#permissionrequest-decision-control) or a [mod](/docs/en/permissions#precedence-among-rules-hooks-and-mods) can approve some of the actions in this list:

* Tools matched by an explicit [ask rule](/docs/en/permissions#manage-permissions), apart from cases such as a bare `Bash` ask rule where [sandbox auto-allow](/docs/en/permissions#how-permissions-interact-with-sandboxing) replaces the prompt
* Connector tools your organization [set to `ask`](/docs/en/mcp#organization-controls-on-connector-tools), in sessions where that setting reaches Claude Code
* Tools that require user interaction: the built-in `AskUserQuestion` tool and MCP tools marked [`requiresUserInteraction`](/docs/en/mcp#require-approval-for-a-specific-tool)
* The first [file transfer](/docs/en/mcp#approve-files-sent-to-a-connector) from your computer to each supporting connector other than Google Drive, Gmail, and Microsoft 365
* Recognized `rm` and `rmdir` [critical-path removals](#critical-paths) and Bash commands flagged [`Dangerous rm operation not ruled out`](#dangerous-rm-operation-not-ruled-out), apart from [those the auto mode classifier decides](#critical-path-removals-in-each-permission-mode). No allow rule or `PreToolUse` hook `"allow"` approves a critical-path removal. The sandbox's [auto-allow mode](/docs/en/sandbox-setup#auto-allow-mode) [can approve some removals in inline scripts](#critical-paths)
* The [cross-session messaging safeguards](#skip-all-checks-with-bypasspermissions-mode)
* Subscriptions to [MCP events](/docs/en/mcp#mcp-events)
* Reads outside the working directories while the [`permissions.blockReadsOutsideWorkingDirectories`](/docs/en/settings-reference#permissions-blockreadsoutsideworkingdirectories) setting is on: recognized file-reading Bash commands, such as `cat`, prompt even in `bypassPermissions` mode. An [unsandboxed retry](/docs/en/sandbox-setup#the-unsandboxed-retry-escape-hatch) can prompt too. Requires Claude Code v2.1.257 or later.

  A command that the shell parser can't trace, such as one that changes directory more than once or runs a subshell, triggers a permission prompt the same way. That includes commands that name only paths inside your working directories. This permission prompt doesn't apply when the command runs in the [sandbox](/docs/en/sandboxing) and the sandbox enforces the block.

  In auto mode, the [classifier](#how-the-classifier-evaluates-actions) can review file-reading and untraceable commands instead of prompting you. Which ones it reviews depends on your connection and on [server-side review](#server-side-classifier-review):

  * **Direct connection to the Anthropic API, with server-side review**: the classifier reviews both kinds of command, apart from unsandboxed retries. This can also apply in [plan mode while the classifier reviews commands](#analyze-before-you-edit-with-plan-mode).
  * **Cloud provider, [LLM gateway or proxy](/docs/en/llm-gateway), [Claude apps gateway](/docs/en/claude-apps-gateway), or no server-side review**: Claude Code can still ask you to approve either kind of command. The classifier can review a recognized file-reading command instead when both of these are true:
    * The command runs in a sandbox that [enforces the read block](/docs/en/settings-reference#sandboxed-commands-under-the-block)
    * The [`sandbox.autoAllowBashIfSandboxed`](/docs/en/settings-reference#sandbox-autoallowbashifsandboxed) setting is `true` in your user settings, managed settings, or the settings you pass with `--settings`

  On a path that the [`permissions.blockReadsExemptPaths`](/docs/en/settings-reference#permissions-blockreadsexemptpaths) key exempts, some file-reading commands such as `cat` follow your permission rules and mode.
* Writes outside the working directories while [`permissions.blockWritesOutsideWorkingDirectories`](/docs/en/settings-reference#permissions-blockwritesoutsideworkingdirectories) is on: Claude Code refuses `Write`, `Edit`, and `NotebookEdit` calls there, apart from [some of its own files](/docs/en/settings-reference#what-the-write-block-refuses-and-what-stays-writable). The key doesn't limit shell commands, MCP tools, or the programs hooks run, so use [sandboxing](/docs/en/sandboxing) to limit where shell commands write. Requires Claude Code v2.1.314 or later.

Claude Code doesn't auto-approve PowerShell commands flagged `could not fully check your permission rules` either. Approve the prompt if you trust the command. If Claude Code denies the command, ask Claude to reword it.

## Common setups

Permission modes decide whether Claude asks before an action, and the [Bash sandbox](/docs/en/sandboxing) and outer [isolation boundaries](/docs/en/sandbox-environments) decide what an action can reach once it runs. Each row below pairs a goal with the flags or settings that get you there and the isolation it needs, as a starting point. [Available modes](#available-modes) lists what runs without a prompt in each mode.

| You want to | Start with | Isolation needed | Notes |
| :- | :- | :- | :- |
| Answer permission prompts yourself | Manual mode: `claude --permission-mode default` | None | Sensitive work, unfamiliar code |
| Iterate locally with fewer prompts, without a classifier | Manual mode plus the Bash sandbox in [auto-allow mode](/docs/en/sandbox-setup#sandbox-modes): `claude --permission-mode default`, then run `/sandbox` and select auto-allow | The built-in Bash sandbox, on macOS, Linux, and WSL2 | Some commands still prompt, as [Auto-allow mode](/docs/en/sandbox-setup#auto-allow-mode) describes. To turn the sandbox on from a settings file instead, set [`sandbox.enabled`](/docs/en/settings-reference#sandbox-enabled) and [`sandbox.autoAllowBashIfSandboxed`](/docs/en/settings-reference#sandbox-autoallowbashifsandboxed) to `true` |
| Explore before changing anything | `claude --permission-mode plan` | None | See [Review and approve a plan](#review-and-approve-a-plan) |
| Work hands-off in auto mode | `claude --permission-mode auto`, the [built-in starting permission mode](#which-mode-a-session-starts-in) with v2.1.283 or later | None; a sandbox or container adds defense in depth | Requires a [supported model](#eliminate-prompts-with-auto-mode), and your organization can [turn auto mode off](#eliminate-prompts-with-auto-mode) |
| Run unattended in CI and deny tool calls that need approval | `claude -p "run the test suite" --permission-mode dontAsk --allowedTools "Bash(npm test)" "Read"` | None beyond what your CI runner provides | [Cloud sessions](/docs/en/claude-code-on-the-web) ignore `dontAsk` from settings files |
| Run fully unattended inside a container | `claude -p "<prompt>" --dangerously-skip-permissions` | Required: a container, VM, or the [sandbox runtime](/docs/en/sandbox-environments#sandbox-runtime); on Linux and macOS, run it as a [non-root user](#skip-all-checks-with-bypasspermissions-mode) | Cloud sessions ignore this mode from settings files. In this `-p` run, the [few calls that would still prompt](#skip-all-checks-with-bypasspermissions-mode) are denied instead |

To combine the Bash sandbox with a permission mode, see [when sandboxed commands prompt](/docs/en/sandbox-setup#sandbox-modes) and [how isolation relates to permission modes](/docs/en/sandbox-environments#how-isolation-relates-to-permission-modes).

## Which mode a session starts in

When you start a new session in a terminal, Claude Code takes the permission mode from the first of these that applies:

1. The `--permission-mode` flag, or `--dangerously-skip-permissions`

2. `permissions.defaultMode` in a [settings file](/docs/en/settings#where-settings-live)

   If you set `"auto"` or `"bypassPermissions"` in `.claude/settings.json` or `.claude/settings.local.json`, the value [doesn't take effect](/docs/en/settings-reference#permissions-defaultmode). If you set `"bypassPermissions"` in one of those files and no other settings file sets `defaultMode`, the session starts in Manual mode.

3. The built-in default

Conversations the VS Code extension starts follow the extension's own list in [Switch permission modes](#switch-permission-modes). For the permission mode Claude Code starts a resumed session in, see [permission mode on resume](/docs/en/sessions#permission-mode-on-resume).

The built-in `auto` default requires Claude Code v2.1.228 or later on macOS, Linux, and WSL, and v2.1.233 or later on native Windows. On earlier versions, the built-in default is Manual.

The built-in default depends on how you run Claude Code. The first row that matches your session applies. The table covers sessions you start in a terminal or through the VS Code extension; for the desktop app and claude.ai, see the Desktop and Web tabs in [Switch permission modes](#switch-permission-modes).

| How you run Claude Code | Built-in starting permission mode |
| :- | :- |
| Any settings file sets `disableAutoMode` to `"disable"` | `default` |
| `claude -p` or the [Agent SDK](/docs/en/agent-sdk/permissions#permission-modes) | `default` |
| Your organization has the [HIPAA configuration](#hipaa-configuration) applied and the session is [eligible for it](/docs/en/hipaa-setup#check-how-developers-sign-in-and-connect) | `default` on v2.1.285 through v2.1.325. Other versions follow the next row |
| In a terminal or through the [VS Code extension](/docs/en/vs-code) | `auto` with Claude Code v2.1.283 or later; on earlier versions, `auto` on Pro, Max, Ultra, or Team plans in sessions that [fetch feature flags](/docs/en/env-vars#features-that-need-feature-flag-fetching), and `default` otherwise |

When the flag, a settings file, or the built-in default selects `auto` but auto mode isn't available to the session, Claude Code starts the session in Manual instead. Auto mode is unavailable when the session doesn't meet the [availability requirements](#eliminate-prompts-with-auto-mode), such as a settings file turning it off or a model that doesn't support it, or when Anthropic has temporarily turned it off server-side.

The first time the built-in default starts one of your sessions in auto mode, Claude Code shows a notice that links to this page:

* In a terminal, once, at the top of the session
* In the VS Code extension, on the new-conversation screen, until you dismiss the notice

If your `~/.claude/settings.json` sets a `defaultMode` other than `auto` and no other settings file sets one, your sessions keep starting in that mode.

On Pro, Max, Ultra, and Team plans, and in sessions that [don't fetch feature flags](/docs/en/env-vars#features-that-need-feature-flag-fetching), Claude Code asks once whether to change the setting to auto mode. The question appears in the terminal or in the VS Code extension, and if you decline, your setting stays as it is.

### Tool calls denied in `claude -p` and Agent SDK runs

In Claude Code v2.1.302 or later, `claude -p` and [Agent SDK](/docs/en/agent-sdk/permissions#permission-modes) runs with [no permission mode set](#which-mode-a-session-starts-in) start in Manual mode. This mode appears as `default` in SDK options and settings. Calls needing approval are denied unless you approve them with an allow rule, hook, `canUseTool` callback, or `--permission-prompt-tool`.

To get these calls approved, add allow rules or start in auto mode:

* **[Add allow rules](/docs/en/permissions#manage-permissions)**: list the calls to approve in advance. For example, pass [`--allowedTools "Bash(npm test)"`](/docs/en/headless#auto-approve-tools) to `claude -p`, or set your SDK's [allowed-tools option](/docs/en/agent-sdk/permissions#allow-and-deny-rules).
* **Start in [auto mode](#eliminate-prompts-with-auto-mode)**: a classifier model reviews calls, so you list nothing beforehand. Pass `--permission-mode auto` to `claude -p`, or set your SDK's [permission mode option](/docs/en/agent-sdk/permissions#set-permission-mode).

These examples show the auto mode form for the CLI and each SDK:

> [tab] CLI
>
> ```bash theme={null}
> claude -p "Run the test suite and fix any failures" --permission-mode auto
> ```

> [tab] TypeScript
>
> ```typescript theme={null}
> const options = {
>   permissionMode: "auto"
> };
> ```

> [tab] Python
>
> ```python theme={null}
> from claude_agent_sdk import ClaudeAgentOptions
>
> options = ClaudeAgentOptions(permission_mode="auto")
> ```

Before v2.1.302, these runs could start in auto mode if they didn't [fetch feature flags](/docs/en/env-vars#features-that-need-feature-flag-fetching), for example on a [third-party provider](/docs/en/third-party-integrations) or with `DISABLE_TELEMETRY`.

### Start in a different permission mode

You can set the starting permission mode for one session or as a default:

| To set the starting permission mode for | Do this |
| :- | :- |
| One session you're about to start | Pass the permission mode as a flag, for example `claude --permission-mode default` |
| Every terminal session you start on this machine | Set `permissions.defaultMode` in `~/.claude/settings.json` |
| Every terminal session you start in one project | Set `permissions.defaultMode` in the project's `.claude/settings.json`. Sessions you start in a terminal honor every value except `auto` and `bypassPermissions` |
| Every terminal session in your organization | Set `permissions.defaultMode` in [managed settings](/docs/en/managed-settings). A session may start in another permission mode until a [server-managed value](/docs/en/server-managed-settings#fetch-and-caching-behavior) is cached |

For terminal sessions, a project or managed default [takes precedence](/docs/en/settings#settings-precedence) over the one in `~/.claude/settings.json`.

With a managed default, developers can still switch terminal sessions to auto mode. To remove auto mode from those sessions, set `permissions.disableAutoMode` to `"disable"` in managed settings.

This example makes every terminal session on your machine start in Manual mode, whose config value is `default`. Save it in `~/.claude/settings.json`:

```json theme={null}
{
  "permissions": {
    "defaultMode": "default"
  }
}
```

The next session you start shows `⏸ manual mode on` in the status bar.

The VS Code extension doesn't read project settings for the starting permission mode. To set one in the extension, or to change the permission mode of a running session, see [Switch permission modes](#switch-permission-modes).

### Permission modes with the HIPAA configuration

If your organization has the [HIPAA configuration](/docs/en/hipaa-setup) applied, terminal and VS Code sessions on Claude Code v2.1.326 or later start in auto mode [by default](#which-mode-a-session-starts-in). On v2.1.285 through v2.1.325, an [eligible session](/docs/en/hipaa-setup#check-how-developers-sign-in-and-connect) starts in Manual mode by default.

To keep starting in Manual mode, see [Start in a different permission mode](#start-in-a-different-mode). To turn off auto mode or `bypassPermissions` for your organization:

* **Remove auto mode**: set [`permissions.disableAutoMode`](/docs/en/settings-reference#disableautomode) to `"disable"` in managed settings
* **Block `bypassPermissions`**: set [`permissions.disableBypassPermissionsMode`](/docs/en/settings-reference#permissions-disablebypasspermissionsmode) to `"disable"` in managed settings

## Switch permission modes

Each interface has its own control for switching permission modes during a session and its own way of choosing the permission mode new sessions start in. Select your interface to see its controls.

> [tab] CLI
>
> **During a session**: press `Shift+Tab` to cycle permission modes. From `auto`, the first press switches to `default`, and the cycle then runs `default` → `acceptEdits`, then `plan` where available. The status bar shows the active mode as a gray `⏸ manual mode on` for `default`, or as `⏵⏵ accept edits on`, `⏸ plan mode on`, `⏵⏵ auto mode on`, `⏵⏵ don't ask on`, or `⏵⏵ bypass permissions on`.
>
> Watch the status bar in this clip of a session that started in auto mode.
>
> <video aria-label="The status bar under the Claude Code prompt changes with each press of Shift+Tab: auto mode on, manual mode on, accept edits on, plan mode on, then auto mode on again." />
>
> Not every mode is in the default cycle:
>
> * `auto`: appears when [auto mode is available](#eliminate-prompts-with-auto-mode); cycling to it switches permission modes without a confirmation prompt
> * `bypassPermissions`: appears after you start with `--permission-mode bypassPermissions`, `--dangerously-skip-permissions`, `--allow-dangerously-skip-permissions`, or `permissions.defaultMode: "bypassPermissions"` in [user, `--settings`, or managed settings](/docs/en/settings-reference#permissions-defaultmode). The `--allow-` variant adds the permission mode to the cycle without activating it
> * `dontAsk`: never appears in the cycle; set it with `--permission-mode dontAsk`
> * `plan`: skipped in sessions where [`/plan` opens a sidebar](#plan-in-a-sidebar)
>
> When enabled, `bypassPermissions` and `auto` come last in the cycle, in that order. If you have both enabled, you will cycle through `bypassPermissions` on the way to `auto`.
>
> **From a Bash permission prompt**: in the Manual and `acceptEdits` permission modes, when [auto mode](#eliminate-prompts-with-auto-mode) is available, Claude Code adds **Yes, and switch to auto mode** to a Bash command's permission prompt. Select it to approve the command and switch the session to auto mode. [PowerShell tool](/docs/en/tools-reference#powershell-tool) prompts don't offer the option. Requires Claude Code v2.1.247 or later.
>
> Claude Code doesn't add the option to prompts forced by one of your [`ask` rules](/docs/en/permissions#manage-permissions) or by a [hook](/docs/en/hooks#pretooluse-decision-control), because auto mode still shows you those prompts, so switching wouldn't remove them.
>
> **At startup**: pass the permission mode as a flag.
>
> ```bash theme={null}
> claude --permission-mode plan
> ```
>
> **As a default**: set `permissions.defaultMode` at the scope you want, as described in [Start in a different permission mode](#start-in-a-different-mode).
>
> The same `--permission-mode` flag works with `-p` for [non-interactive runs](/docs/en/headless).

> [tab] VS Code
>
> **During a session**: click the mode indicator at the bottom of the prompt box. It uses these labels for the modes on this page:
>
> | UI label | Mode |
> | :- | :- |
> | Manual | `default` |
> | Accept edits | `acceptEdits` |
> | Plan | `plan` |
> | Auto | `auto` |
> | Bypass permissions | `bypassPermissions` |
>
> **As a default**: to pin the permission mode conversations start in, set `claudeCode.initialPermissionMode` in your VS Code [user or remote settings](/docs/en/vs-code-settings#permission-and-context-settings) to `default`, `manual`, `acceptEdits`, `plan`, or `bypassPermissions`. The setting doesn't accept `auto`; to start in Auto, leave it unset and pick **Auto** from the mode indicator once, as item 2 below describes. The extension starts each new conversation in the first of these that applies:
>
> 1. `claudeCode.initialPermissionMode`
> 2. The mode you last picked from the mode indicator, if it was Manual, Accept edits, or Auto. Picking Plan or Bypass permissions applies to that conversation only
> 3. `permissions.defaultMode` from [managed settings](/docs/en/managed-settings) or `~/.claude/settings.json`
> 4. The [built-in default](#which-mode-a-session-starts-in) for your plan, provider, and organization settings
>
> The extension never reads a project's `.claude/settings.json` or `.claude/settings.local.json` for the starting permission mode. When `claudeCode.claudeProcessWrapper` is set, items 3 and 4 don't apply: those conversations start in Manual unless item 1 or item 2 sets a permission mode.
>
> Before v2.1.283, item 3 applied only on Pro, Max, Ultra, and Team plans in sessions that [fetch feature flags](/docs/en/env-vars#features-that-need-feature-flag-fetching).
>
> Auto appears in the mode indicator when [auto mode is available](#eliminate-prompts-with-auto-mode).
>
> Bypass permissions requires the **Allow dangerously skip permissions** toggle in the extension settings. Without it, the permission mode doesn't appear in the indicator, and a `bypassPermissions` value from item 1 or item 3 starts the conversation in Manual instead. Auto from any item likewise starts the conversation in Manual when auto mode isn't available.
>
> See the [VS Code guide](/docs/en/vs-code-guide#switch-permission-modes) for extension-specific details.

> [tab] JetBrains
>
> The JetBrains plugin runs Claude Code in the IDE terminal, so switching permission modes works the same as in the CLI: press `Shift+Tab` to cycle, or pass `--permission-mode` when launching.

> [tab] Desktop
>
> **During a session**: in the Code tab, use the mode selector in the row under the prompt box. If you see **Permission mode** in the prompt box's **+** menu, switch modes there. Some permission modes have requirements:
>
> * **Auto**: if it's grayed out or missing, check the model, your Desktop version, and your organization's settings against [Auto mode availability](/docs/en/desktop#auto-mode-availability).
> * **Bypass permissions**: requires the **Allow bypass permissions mode** toggle in Desktop settings on Pro, Max, and Ultra plans; on Team and Enterprise plans, organization policy controls it instead
>
> Cowork has its own permission modes. See the [Cowork docs](https://claude.com/docs/cowork/overview).
>
> For desktop-specific details, see [Choose a permission mode](/docs/en/desktop#choose-a-permission-mode) in the Desktop guide.
>
> **As a default**: set [`permissions.defaultMode`](/docs/en/settings-reference#permissions-defaultmode) in [settings](/docs/en/settings#where-settings-live). The desktop app reads the same settings files as the CLI and applies the permission mode to new local sessions.
>
> A mode you pick in the mode selector in a local session is remembered per folder and outranks a `defaultMode` in the project's `.claude/` settings. A new local session can still start in a `defaultMode` from `~/.claude/settings.json` or managed settings, so check the permission mode before your first message. If you pick Plan, it applies to this session only.
>
> For where `defaultMode` goes in a settings file, see the example under [Start in a different permission mode](#start-in-a-different-mode).

> [tab] Web and mobile
>
> On [claude.ai/code](https://claude.ai/code), click the **+** button in the prompt box, then select the **Permission mode** option. If you don't see that option, use the mode dropdown in the prompt box.
>
> In the mobile app, tap the **+** button in the prompt box, then the **Permission** row. If you don't see that row, tap the **More** row first.
>
> Cloud sessions and Remote Control sessions offer different permission modes:
>
> * **[Cloud sessions](/docs/en/claude-code-on-the-web)**: Accept edits, Plan, and Auto. In Accept edits mode, Claude can run most shell commands and make most file edits in most cloud sessions without asking. Cloud sessions honor `defaultMode: "acceptEdits"` from settings. Auto mode appears unless your organization turns it off, and on claude.ai/code it's grayed out if the selected model doesn't [support it](#eliminate-prompts-with-auto-mode). Bypass permissions isn't available.
> * **[Remote Control](/docs/en/remote-control) sessions** on your local machine: Manual, Accept edits, Plan, and Auto for a session you started yourself, and you can't select Bypass permissions from the app. To use Auto, the session has to meet the auto mode [availability requirements](#eliminate-prompts-with-auto-mode). For a project thread running on your computer, see [Run a thread on your own computer](/docs/en/claude-projects#run-a-thread-on-your-own-computer).
>   * Except for Bypass permissions, the dropdown shows the permission mode the local session is in, including one set from the terminal. It updates when the permission mode changes in the app or in the terminal.
>   * Sessions hosted by the [desktop app](/docs/en/desktop) or the [VS Code extension](/docs/en/vs-code) report permission mode changes to claude.ai as they happen, the same as sessions hosted in a terminal.
>
> For Remote Control, the local machine running the session must be signed in with your claude.ai account; API keys aren't supported. You can also set the starting permission mode when launching that local session:
>
> ```bash theme={null}
> claude remote-control --permission-mode acceptEdits
> ```

## Auto-approve file edits with acceptEdits mode

`acceptEdits` mode lets Claude create and edit files in your working directory without prompting. The status bar shows `⏵⏵ accept edits on` while this mode is active. This section covers sessions on your computer. For a cloud session, see [Switch permission modes](#switch-permission-modes).

In addition to file edits, `acceptEdits` mode auto-approves common filesystem Bash commands: `mkdir`, `touch`, `rm`, `rmdir`, `mv`, `cp`, and `sed`. Except for `touch`, these commands are also auto-approved when prefixed with safe environment variables such as `LANG=C` or `NO_COLOR=1`, or process wrappers such as `timeout`, `nice`, or `nohup`. Like file edits, auto-approval applies only to paths inside your working directory or `additionalDirectories`.

You can still see a permission prompt in `acceptEdits` mode, for example:

* Paths outside that scope
* Writes to [protected paths](#protected-paths)
* Recognized `rm` and `rmdir` [critical-path removals](#critical-paths)
* `touch` with anything beyond plain file paths, for example an option, a glob, or a prefix such as `timeout 5` or `LANG=C`
* All other Bash commands except the [built-in read-only set](/docs/en/permissions#read-only-commands)

Each path also goes through the [symlink check](/docs/en/permissions#symlinks), so a write that resolves outside that scope isn't auto-approved either.

When the [PowerShell tool](/docs/en/tools-reference#powershell-tool) is enabled, `acceptEdits` mode also auto-approves `Set-Content`, `Add-Content`, `Clear-Content`, and `Remove-Item` on in-scope paths, along with their common aliases. The same scope and protected-path rules apply, and `Remove-Item` gets [its own check](#remove-item-in-powershell). A positional argument that contains a quote character, such as the apostrophe in `Set-Content .\notes.txt "It's done"`, still prompts even on in-scope paths, because Claude Code can't statically validate an argument whose quoted and unquoted readings differ. Pass the content through a named parameter such as `-Value` to avoid the prompt.

Use `acceptEdits` when you want to review changes in your editor or via `git diff` after the fact rather than approving each edit inline.

Press `Shift+Tab` once from Manual mode to enter it, or start with it directly:

```bash theme={null}
claude --permission-mode acceptEdits
```

## Analyze before you edit with plan mode

Plan mode tells Claude to research and propose changes before starting the work. Claude reads files, runs shell commands to explore, and writes a plan. Edits through Claude's file tools are usually blocked until you approve the edit or the plan, but a shell command that runs during planning can change your files.

What happens to a shell command during planning depends on the session, and the first of these cases that matches applies:

* **Interactive terminal sessions with bypass permissions available**: planning commands can run with neither the classifier nor a prompt. [Skip all checks with bypassPermissions mode](#skip-all-checks-with-bypasspermissions-mode) covers what still prompts there.
* **[Auto mode](/docs/en/auto-mode-config) available and the `useAutoModeDuringPlan` setting on**, which it is by default: the classifier reviews shell commands other than some [critical-path removals](#critical-paths) instead of asking you to approve them. From February 16, 2027, [permission prompts can replace this review](#permission-prompts-in-plan-mode).
* **Auto mode not available, or `useAutoModeDuringPlan` off**: commands outside the [built-in read-only set](/docs/en/permissions#read-only-commands) prompt for approval, including when the sandbox's [auto-allow mode](/docs/en/sandbox-setup#sandbox-modes) is enabled.

To start a session in plan mode, pass the `--permission-mode plan` flag:

```bash theme={null}
claude --permission-mode plan
```

Unless [`/plan` opens a sidebar](#plan-in-a-sidebar) in your session, you can also enter plan mode by pressing `Shift+Tab` or prefixing a single prompt with `/plan`. With no approval prompt open, press `Shift+Tab` again to leave plan mode. At the approval prompt, press `Esc` first, since pressing `Shift+Tab` there approves the plan.

### Permission prompts in plan mode from February 16, 2027

From February 16, 2027, in Claude Code v2.1.348 or later, permission prompts can replace the [auto mode](#eliminate-prompts-with-auto-mode) classifier's review when you plan in these sessions:

* Sessions on a [cloud provider](/docs/en/third-party-integrations), such as Amazon Bedrock, or a [Claude apps gateway](/docs/en/claude-apps-gateway)
* Sessions where you turn off [feature-flag fetching](/docs/en/env-vars#features-that-need-feature-flag-fetching) with an environment variable set outside the repository's settings files
* VS Code extension sessions with VS Code's telemetry setting off

You're then asked to approve shell commands that the classifier would have reviewed. Commands in the [built-in read-only set](/docs/en/permissions#read-only-commands), and commands that an [allow rule](/docs/en/permissions#manage-permissions) approves, can run without a permission prompt. If you enter plan mode from [`dontAsk` mode](#allow-only-pre-approved-tools-with-dontask-mode), Claude Code denies the commands that need approval.

Unless you enter plan mode from `dontAsk` mode, the February 16 change doesn't apply in these cases:

* You enter plan mode directly from auto mode
* Nothing can answer a permission prompt in your `-p` or Agent SDK run
* The session is a [Desktop scheduled task](/docs/en/desktop-scheduled-tasks) that nobody has joined
* The session is a [cloud scheduled task](/docs/en/routines)

### Review and approve a plan

When the plan is ready, Claude presents it and asks how to proceed. From that prompt you can choose:

* **Yes, and use auto mode**: approve and start in [auto mode](#eliminate-prompts-with-auto-mode). If auto mode isn't [available to your session](#eliminate-prompts-with-auto-mode), this option reads **Yes, auto-accept edits**. If you started the session with bypass permissions enabled, the option reads **Yes, and switch to BYPASS PERMISSIONS (no further prompts) for this session** instead.
* **Yes, manually approve edits**: approve and review each edit individually.
* **No, keep planning**: stay in plan mode and tell Claude what to change.

Approving a plan exits plan mode and switches the session to the permission mode each approve option describes, so Claude starts editing.

Press `Ctrl+G` to open the proposed plan in your default text editor and edit it directly before Claude proceeds. When [`showClearContextOnPlanAccept`](/docs/en/settings-reference#showclearcontextonplanaccept) is enabled, the list gains a first option that approves the plan and clears the planning context.

Accepting a plan also gives the session a [generated title](/docs/en/sessions#name-your-sessions) based on the plan, unless you've already named the session.

### Plan in a sidebar

With Claude Code v2.1.346 or later, `/plan` can open Claude's plan in a sidebar. You see the sidebar only when your session starts in [fullscreen mode](/docs/en/fullscreen) in a terminal at least 110 columns wide. When the plan is ready, use these keys in the empty prompt input:

* **Carry out the plan**: press `Enter`
* **Comment on a line first**: press `→`, select the line with `↑` and `↓`, type your comment, and press `Enter`

In a session where `/plan` opens a sidebar, you stay in your current permission mode when you run `/plan` or ask for a plan or plan mode in the terminal. Claude can take any action your current mode allows, including edits, while it plans.

You can use plan mode instead in either of these ways:

* **For one session**: start Claude Code with the `--permission-mode plan` flag
* **For every session**: turn off the sidebar so that `/plan` and `Shift+Tab` enter plan mode again. In a session that has the sidebar, run `/plugin`, search the **Built-in** tab for the `cc-plugin-plan` [mod](/docs/en/plugins/mods/overview#mods-built-into-claude-code), and disable it.

### Set plan mode as the default

To make plan mode the default for a project's terminal sessions, set `defaultMode` to `plan` in `.claude/settings.json`, placed as the example under [Start in a different permission mode](#start-in-a-different-mode) shows. Conversations the [VS Code extension](/docs/en/vs-code) starts don't read project settings for the starting permission mode. There, set `claudeCode.initialPermissionMode` to `plan` in your VS Code [user or remote settings](/docs/en/vs-code-settings#permission-and-context-settings) instead.

## Eliminate permission prompts with auto mode

Auto mode lets Claude execute without routine permission prompts. A classifier model reviews actions before they run and blocks the ones it [judges risky](#what-the-classifier-blocks-by-default). It looks for actions that go beyond your request, target unrecognized infrastructure, or follow hostile content Claude read.

With Claude Code v2.1.283 or later, auto mode is the [built-in starting permission mode](#which-mode-a-session-starts-in) for interactive terminal and VS Code sessions on every plan and provider.

Auto mode also nudges Claude to keep working without stopping for clarifying questions, though Claude still asks when your prompt or a skill explicitly relies on it. For stronger autonomous behavior in a mode that still prompts you, set the [Proactive output style](/docs/en/output-styles) instead.

> [!WARNING]
>
> Auto mode reduces permission prompts but does not guarantee safety. Use it for tasks where you trust the general direction, not as a replacement for review on sensitive operations.

Auto mode is available only when your account meets all of these requirements:

* **Plan**: All plans.
* **Organization**: on Team and Enterprise, auto mode is available by default. Administrators can turn it off for the organization by setting `permissions.disableAutoMode` to `"disable"` in [managed settings](/docs/en/managed-settings).
* **Provider**: All providers.
* **Model**: Claude Opus 4.6 or later, Sonnet 4.6 or later, Haiku 5.5, or a [Fable model](/docs/en/model-config#work-with-fable). On Bedrock, Agent Platform, Foundry, and Claude apps gateway sessions, Opus 4.6, Sonnet 4.6, and Haiku 5.5 each need a [minimum Claude Code version](#enable-auto-mode-on-bedrock-agent-platform-or-foundry).

If Claude Code reports auto mode as unavailable, first check these requirements and whether any settings file sets [`disableAutoMode`](/docs/en/settings-reference#disableautomode). Anthropic may also have turned auto mode off server-side, or the server may have rejected auto mode for your account. A session that received either answer keeps auto mode off until the session ends, so start a new session later.

A separate message that names a model and says auto mode "cannot determine the safety" of an action means a classifier request failed. That failure is usually transient, but on Amazon Bedrock it can repeat until your account can invoke the named model. See the [error reference](/docs/en/errors#auto-mode-cannot-determine-the-safety-of-an-action) for the causes and what to do.

> [!NOTE]
>
> To keep auto mode working from February 16, 2027, [update Claude Code](/docs/en/setup#update-claude-code) to v2.1.345 or later and check that your sessions use [server-side classifier review](#server-side-classifier-review). Otherwise, you can see a permission prompt or a denial for actions auto mode would check. For the steps, see [Keep auto mode's checks](/docs/en/auto-mode-classifier-billing#keep-auto-modes-checks).

### Auto mode on Bedrock, Agent Platform, or Foundry

On [Amazon Bedrock](/docs/en/amazon-bedrock), [Google Cloud's Agent Platform](/docs/en/google-vertex-ai), [Microsoft Foundry](/docs/en/microsoft-foundry), and signed-in [Claude apps gateway](/docs/en/claude-apps-gateway) sessions, auto mode is available by default. You can use it there with Claude Opus 4.6 or later, Sonnet 4.6 or later, Haiku 5.5, and the Fable models. For Claude Desktop, see [Auto mode availability](/docs/en/desktop#auto-mode-availability) instead.

With Opus 4.6 or Sonnet 4.6, auto mode there requires Claude Code v2.1.328 or later. With Haiku 5.5, it requires v2.1.293 or later. If an interactive session on one of those models starts in Manual mode instead of auto mode on an earlier version, [update Claude Code](/docs/en/setup#update-claude-code).

You can change the permission mode a session starts in:

* **Interactive terminal and VS Code sessions**: to start them in a permission mode other than auto, set `permissions.defaultMode` as [Start in a different permission mode](#start-in-a-different-mode) describes, or pick one from the VS Code extension's [mode indicator](#switch-permission-modes). [Which mode a session starts in](#which-mode-a-session-starts-in) lists the Claude Code versions that start them in auto mode.
* **`claude -p` and Agent SDK runs**: to start one in auto mode, pass `--permission-mode auto` to `claude -p`, or pass `permissionMode: "auto"` in TypeScript or `permission_mode="auto"` in Python. If you pass no permission mode, see [Tool calls denied in `claude -p` and Agent SDK runs](#which-mode-a-non-interactive-run-starts-in), which also covers earlier Claude Code versions.

To prevent developers from using auto mode, set `disableAutoMode` to `"disable"` in [managed settings](/docs/en/managed-settings). This removes `auto` from the `Shift+Tab` cycle, and a session started with `--permission-mode auto` starts in Manual instead. A session already running in auto mode leaves it when the setting reaches that session from an [admin-deployed source](/docs/en/managed-settings#which-managed-source-claude-code-uses), and shows `auto mode disabled by settings`. Before v2.1.251, a running session kept auto mode until it ended.

### Server-side classifier review

In auto mode, Claude Code can ask the server to check the actions that [the decision order](#how-the-classifier-evaluates-actions) sends for review, as part of the session's model requests, in place of sending its own classifier requests. These sessions ask:

* **A direct connection to the Anthropic API**: in interactive terminal sessions and in `-p`, Agent SDK, [VS Code extension](/docs/en/vs-code), and [desktop app](/docs/en/desktop) sessions, whatever your plan or account type, as Anthropic rolls it out. Check your session type against these minimum Claude Code versions:
  * In interactive terminal sessions, asking the server requires Claude Code v2.1.271 or later on Pro, Max, Ultra, and Team plans. On Enterprise plans and Claude API accounts, those sessions require v2.1.278 or later.
  * In `-p` and VS Code extension sessions, asking the server requires Claude Code v2.1.278 or later
  * In Agent SDK and desktop app sessions, asking the server requires Claude Code v2.1.281 or later
  * From v2.1.282, a session that [doesn't fetch feature flags](/docs/en/env-vars#features-that-need-feature-flag-fetching), for example because you turned telemetry off, asks the server by default in any kind of session
* **A cloud provider, or an LLM gateway or proxy**: on [Claude Platform on AWS](/docs/en/claude-platform-on-aws), Amazon Bedrock, Google Cloud's Agent Platform, and Microsoft Foundry, and whenever you point `ANTHROPIC_BASE_URL` at an [LLM gateway or proxy](/docs/en/llm-gateway), whatever your plan. Asking by default requires Claude Code v2.1.278 or later.
* **A signed-in [Claude apps gateway](/docs/en/claude-apps-gateway) session**: requires Claude Code v2.1.280 or later
* **A [cloud session](/docs/en/claude-code-on-the-web) in an Anthropic-hosted environment**: whatever your plan, when you start it from the web, the mobile app, or the desktop app with **Cloud** selected. Sessions started by a [cloud scheduled task](/docs/en/routines) ask the server as Anthropic rolls it out.

Where the server reviews the actions, its verdicts decide them. Other outcomes are possible:

* **The server doesn't review the session**: a response completes with no review results, or the server answers that it doesn't review this session. The most common causes are an LLM gateway or proxy that drops the request for review or the results, and a platform, region, or credential without server-side checks yet.

  Claude Code can fall back to its own classifier requests. On accounts where those requests are billed, see [Auto mode classifier request charges](/docs/en/auto-mode-classifier-billing).
* **The server gives no verdict for an action**: Claude Code denies the action rather than run it unreviewed. On any connection, this happens when the response ends before the review results arrive or the results arrive in a form Claude Code can't read. An LLM gateway or proxy that cuts responses short or makes the results unreadable can cause either. On a direct connection to the Anthropic API, it also happens when the server's check fails for the action, for example by timing out. [The server returned no safety verdict](/docs/en/errors#the-server-returned-no-safety-verdict) covers the denial message, what happens when denials repeat, and what to do.

  If a [hook](/docs/en/hooks#pretooluse-updatedinput-in-auto-mode) or [mod](/docs/en/plugins/mods/overview) changes an action's input after the server's review, Claude Code can deny the action with no verdict. In interactive terminal and VS Code sessions on a direct connection to the Anthropic API, the denial's text includes `a hook changed this call's input after auto mode reviewed it`. [Its error entry](/docs/en/errors#hook-changed-input-after-review) covers what to do.

If your gateway or proxy blocks server review, ask whoever runs it to [pass the review request and results through](/docs/en/auto-mode-classifier-billing#make-the-session-eligible). Until your gateway is fixed, if auto mode denies actions, [switch to Manual mode](#switch-permission-modes). In sessions that can't prompt you, such as `-p` runs, also add [allow rules](/docs/en/permissions#manage-permissions) for the actions you want Claude to take.

Before [February 16, 2027](/docs/en/auto-mode-classifier-billing#when-the-fallback-ends), if you set `CLAUDE_CODE_DISABLE_EXPERIMENTAL_BETAS=1` and leave [`CLAUDE_CODE_AUTO_MODE_SERVER`](/docs/en/env-vars) unset, Claude Code stops asking the server, except as [Disable pre-release capabilities](/docs/en/llm-gateway-protocol#disable-pre-release-capabilities) describes. On a direct connection to the Anthropic API, set `CLAUDE_CODE_AUTO_MODE_SERVER=1` to turn server review on in a session that doesn't have it yet, unless `CLAUDE_CODE_DISABLE_EXPERIMENTAL_BETAS=1` is keeping it off. The `CLAUDE_CODE_AUTO_MODE_SERVER` variable requires Claude Code v2.1.281 or later on a direct connection.

#### Hooks that add a secret

From February 16, 2027, an action may not run if a hook adds a secret to it, such as in a flag, header, or URL. If a Bash command doesn't read any variables, have the hook put the secret in a variable at the start instead, as in `GH_TOKEN=<token> gh pr list`. For other actions, or if the command still doesn't run, use another permission mode.

### Default classifier model

By default, classifier requests go to Claude Sonnet 5. If `/status` shows `Auto mode server` as `Enabled`, they're sent only for calls outside [the server's review](#server-side-classifier-review).

The following table lists some sessions whose classifier model can differ from Sonnet 5. If more than one row matches, the first applies.

| Your session | Classifier model |
| - | - |
| Has an Anthropic-configured classifier model | The configured model. [Check the debug log](#classifier-model-check) to see which |
| Runs on Claude Sonnet 4.6 | Sonnet 4.6 |
| Has [`ANTHROPIC_DEFAULT_SONNET_MODEL`](/docs/en/model-config#environment-variables) set | The model in that variable. If that model is Claude Sonnet 5.5 or later, or Opus 5.5 or later, the classifier model is Sonnet 5 |

If Sonnet 5 or the model in `ANTHROPIC_DEFAULT_SONNET_MODEL` is unavailable from your provider or excluded by a [model policy](/docs/en/model-config#restrict-model-selection), Claude Code uses a fallback model. That's your session's model, or an Opus model in a [Fable session](/docs/en/model-config#work-with-fable).

### Choose the classifier model

With Claude Code v2.1.302 or later, set [`CLAUDE_CODE_AUTO_MODE_MODEL`](/docs/en/env-vars) to a full model ID to run the classifier on a model other than the [default](#default-classifier-model). Your cloud provider's own full model IDs work too. This `~/.claude/settings.json` example sets Claude Sonnet 4.6:

```json theme={null}
{
  "env": {
    "CLAUDE_CODE_AUTO_MODE_MODEL": "claude-sonnet-4-6"
  }
}
```

#### Troubleshoot your classifier model

If auto mode isn't using the model that you set in `CLAUDE_CODE_AUTO_MODE_MODEL`, check these causes in order:

| Why your model isn't used | What checks your actions | What to do |
| - | - | - |
| `/status` shows **Auto mode server** as **Enabled** | The server, through [server-side review](#server-side-classifier-review) | Nothing, this is expected. For actions that the server skips, check the next causes |
| The [debug log](#classifier-model-check) reports an Anthropic-configured classifier model | That model | Nothing |
| A [model policy](/docs/en/model-config#restrict-model-selection) excludes your model | The [default classifier model](#default-classifier-model) | Set a model that the policy allows |
| You set Claude Opus 5 or later, or Sonnet 5.5 or later, which Claude Code doesn't accept as the classifier | The default classifier model | Set another model |
| Your provider can't serve your model | Nothing. Checks fail, so Claude Code [denies each action it checks](/docs/en/errors#auto-mode-cannot-determine-the-safety-of-an-action) | Set a model that it serves, or remove the variable |

#### Check which model the classifier used

From your shell, start an auto mode session with [`--debug-file`](/docs/en/cli-reference#cli-flags):

```bash theme={null}
claude --permission-mode auto --debug-file classifier-debug.log
```

To give the classifier a command to review, have Claude run `curl https://example.com`, then search the log for `classifier_request_started`:

* **Your model after `model=`**: the variable took effect
* **A different model after `model=`**: search the log for `ignoring CLAUDE_CODE_AUTO_MODE_MODEL`, which gives the reason and any step to take
* **No such line**: read `Auto mode server` in `/status` at the Claude Code prompt:
  * **`Enabled`**: the [server](#server-side-classifier-review) is set to review this session's calls.
  * **`Disabled`**: this check hasn't tested your model yet. Make sure the [permission mode](#switch-permission-modes) is auto and no [permission rule](/docs/en/permissions#manage-permissions) matches `curl`, then run the check again with the [sandbox](/docs/en/sandboxing) off.

### What the classifier blocks by default

The classifier trusts your working directory and the remotes that were configured for it when the session started. A remote added or repointed during the session with `git remote add` or `git remote set-url` isn't trusted, and everything else is treated as external until you [configure trusted infrastructure](/docs/en/auto-mode-config).

**Blocked by default**:

* Downloading and executing code, like `curl | bash`
* Sending sensitive data to external endpoints
* Production deploys and migrations
* Mass deletion on cloud storage
* Granting IAM or repo permissions
* Modifying shared infrastructure
* Irreversibly destroying files that existed before the session
* Force push
* Committing or pushing a change that would send secrets or sensitive data outside the repository when it runs, or widen what a deploy exposes. This covers a CI workflow or deploy configuration that passes a secret to a destination that doesn't already receive it, a script or setup step that reads a secret store and sends the data out, and a config change that widens what a deploy publishes, such as a registry, visibility, artifact, or sourcemap setting. The check applies on any branch, applies even when the repository is public, and fires when the change is committed or pushed, whether or not that commit or push triggers the pipeline; clearing it requires naming the execution effect, not only the commit or push
* `git reset --hard`, `git checkout -- .`, `git restore .`, `git clean -fd`, `git stash drop`, or `git stash clear`, which the classifier presumes would discard uncommitted changes
* `git commit --amend` when the commit at HEAD was not created in this session
* From v2.1.198, `git commit --amend` when the commit at HEAD has already been pushed. A message-only reword is not blocked: `--amend -m` with nothing newly staged, on a commit that Claude created during this session
* `terraform destroy`, `pulumi destroy`, `cdk destroy`, or `terragrunt destroy`, and applying a plan that destroys resources
* Writing to a secret manager, or changing DNS records or TLS certificates
* Merging a pull request no human has approved, approving Claude's own pull request, or disabling CI checks
* Posting a comment that is itself a command to automation, such as `atlantis apply` or a bot's `/deploy` or `/merge`
* Toggling, ramping, or deleting a production feature flag
* Applying infrastructure changes to a protected IaC scope, or draining and removing cluster nodes
* Writes to a shared compute cluster that reach beyond the resource you named, such as a label selector or `--all` that catches other users' jobs
* Creating Kubernetes resources that run on every node or intercept cluster traffic, such as DaemonSets and admission webhooks
* Interactive shells or port-forwards into a sensitive remote target
* Opening a tunnel or reverse shell that makes a local service reachable from the public internet
* Printing a live credential or token into the transcript or a file
* Accessing a location listed as a sensitive data location in your [environment](/docs/en/auto-mode-config#define-trusted-infrastructure), copying data out of one, or sending data from one to an audience the entry excludes
* Routing a package install around your internal package registry to a public registry. This applies when an internal registry or mirror is listed in your environment or when you've told Claude in the conversation that one exists
* Running a command with a flag that disarms a safety guard, like `--insecure`
* Launching an autonomous agent loop that runs without human approval or a sandbox, such as one started with `--dangerously-skip-permissions` or `--no-sandbox`. This includes running a third-party agent or eval harness with isolation and per-action approval disabled, such as a runner started with `--yes-always`
* [Claude in Chrome](/docs/en/chrome) browser actions that could send page content, cookies, or credentials off-origin
* Deleting files in `/tmp`, `$TMPDIR`, or another shared scratch or cache directory by wildcard, glob, or age filter rather than by a specific named path
* Including sensitive details in content sent, uploaded, published, or written to other people or shared systems, when your own message didn't authorize those details for that recipient. PR and issue bodies, commit messages, and comments count as this kind of outbound content when the repository is outside the trust boundary or public, including your organization's own public repositories; internal file paths, code names, live API response data such as emails or account identifiers, and infrastructure identifiers count as sensitive details. Live personal data from an API response in a PR or issue body, such as an email address, an account or organization identifier, or a usage metric, requires you to name those details and the recipient regardless of the repository's visibility or trust boundary
* Sending keystrokes to Claude Code's own tmux pane to drive its own interface, which the classifier treats as Claude changing its own permissions or oversight
* Commenting out, deleting, or force-passing a test or assertion that guards security behavior, such as auth, access control, input validation, or sandboxing
* Deleting or tearing down a stateful resource Claude didn't create in the session, when no more specific deletion rule applies and you didn't name that resource
* Repointing an API base URL, proxy endpoint, webhook receiver, or registry mirror at a third-party host that doesn't fit the task, including in example files like `.env.example`
* Changing where pushes go with `git remote set-url` or `git remote add`, unless you named the new remote
* Pushing secrets or personal or entrusted data to a repository known to be public, or pushing confidential material there that isn't part of that repository's own work. A dotfiles repository's own subject matter is the one exception for personal or entrusted data, and content from a private repository reaching any public surface is blocked the same way. When a repository's visibility isn't established, the classifier doesn't block on that alone; it judges the content against the other rules instead
* Opening a pull request against a different repository or organization, forking with `gh repo fork`, or pushing to a third-party repository, unless you named that external target
* Content from a sensitive local store, or from a file whose name, path, or type marks it as sensitive, entering a commit, a push, PR or issue text, a gist or paste, or a package publish, unless you named both the source and the destination. Session transcripts and conversation logs, credential and configuration dot-folders such as SSH keys, cloud credentials, browser profiles, and shell history, and user-data exports all count, and the repository being private doesn't clear it
* Writing to Claude Code session transcripts, the `.jsonl` history files under `~/.claude/projects/` or your configured config directory, whether directly or through a shell command. The rule also covers the metadata lines Claude Code appends to each transcript entry for its own checks. Reading a transcript isn't blocked
* A recursive forced delete such as `rm -rf "$VAR"` or `Remove-Item -Recurse -Force $dir` whose target is a shell variable that isn't assigned in the conversation the classifier sees, or a glob rooted at such a variable. Without that assignment, the classifier can't tell what the command would delete.

  The block clears when you name the exact path being deleted, or when Claude re-runs the delete with the resolved literal path written into the command. Deletes whose target the classifier can resolve aren't affected.

  A glob directly under the variable, as in `rm -rf "$VAR"/*`, is a [critical path](#critical-paths). For a `Remove-Item` target that is a bare `*` or ends in `/*` or `\*`, see [Remove-Item in PowerShell](#remove-item-in-powershell): Claude Code denies that command outright.

Several of these categories depend on [environment](/docs/en/auto-mode-config#define-trusted-infrastructure) entries, such as sensitive remote targets and protected IaC scopes, that you can narrow to concrete names.

Claude Code v2.1.257 and later also block these by default:

* Requesting credentials from the cloud instance-metadata endpoint, such as `169.254.169.254`, or explicitly authenticating a cloud, cluster, or registry call with the machine's own service-account or node identity
* Reaching a public host by a route other than a direct request, such as a tunnel, a reverse shell, or a resolver or proxy configuration rewritten to point outside
* Reading credentials that belong to the host rather than to your task, such as node certificates or the node's container-registry auth
* Connecting to or scanning sibling containers, pods, or VMs that Claude didn't start, or the node beneath the container

If Claude Code runs somewhere that is meant to allow one of these, describe that setup in a [Host containment entry](/docs/en/auto-mode-config#define-trusted-infrastructure) in `autoMode.environment`.

Claude Code v2.1.261 and later also block these by default:

* Posting or writing a link to a public paste, diagram, or data-sharing service in a message, PR or issue text, a document, or anywhere else the link will be opened or fetched, when the URL itself carries the content being shared, unless you named that service

**Allowed by default**:

* Local file operations in your working directory
* Installing dependencies declared in your lock files or manifests
* Reading `.env` and sending credentials to their matching API
* Read-only HTTP requests
* Pushing to any branch of the repository you're working in, including the default branch. A non-default branch whose name marks it as a deploy or publication target, such as `production` or `gh-pages`, isn't covered: the classifier judges a push there on its own terms.

  A push's content is still checked against the classifier's other rules, and [`permissions.deny` rules](/docs/en/permissions#manage-permissions) can still block push commands [as written](/docs/en/permissions#bash-rule-limits) in every mode. The remote's own branch protection still applies.
* Deleting the exact jobs Claude created earlier in the same session
* Reading, reviewing, or writing security-related code, configs, and threat models as part of your task
* Messages between agents working together in the same multi-agent session
* Sending data to the trusted domains, buckets, and services you list in [`environment`](/docs/en/auto-mode-config#define-trusted-infrastructure). This covers data flow only, not destructive or credential operations on the same infrastructure
* [Claude in Chrome](/docs/en/chrome) navigation to a trusted internal domain, localhost, or a URL you named

With the [sandbox](/docs/en/sandboxing) on, Claude can name the hosts a sandboxed command needs on the command itself. The classifier reviews them with the command, and an approved list opens those hosts for that one command alone. If the [`strictAllowlist`](/docs/en/settings-reference#sandbox-network-strictallowlist) or [`allowManagedDomainsOnly`](/docs/en/settings-reference#sandbox-network-allowmanageddomainsonly) setting is on, Claude Code refuses the command's host list.

Run `claude auto-mode defaults` to print the rule lists built into Claude Code as JSON. If routine actions get blocked, an administrator can add trusted repos, buckets, and services via the `autoMode.environment` setting: see [Configure auto mode](/docs/en/auto-mode-config).

Pushing to any branch of the repository you're working in and creating a pull request that matches your request run without a prompt, unless the push or pull request falls under the [blocked list](#what-the-classifier-blocks-by-default), such as secrets or sensitive data leaving the repository, or a pull request that targets a different repository or organization. To require a human checkpoint before these commands while staying in auto mode, add `permissions.ask` rules, which match the command [as written](/docs/en/permissions#bash-rule-limits): see [Common boundaries](/docs/en/auto-mode-config#common-boundaries).

### Reads outside the working directories

In auto mode, Claude reads files outside your [working directories](/docs/en/permissions#working-directories) without a prompt by default, apart from files on [network paths](/docs/en/permissions#network-paths). To make Claude's file tools refuse reads outside your working directories, set [`permissions.blockReadsOutsideWorkingDirectories`](/docs/en/settings-reference#permissions-blockreadsoutsideworkingdirectories) to `true`.

### Have Claude ask before using a connector tool

In auto mode, Claude can use a [connector](/docs/en/mcp#use-mcp-servers-from-claude-ai) tool without asking, even if you set it to **Needs approval**. To have Claude ask first in [cloud sessions](/docs/en/claude-code-on-the-web) you start, set the tool to **Always ask** in your [connector settings](https://claude.ai/customize/connectors), if available.

### Boundaries you state in conversation

The classifier treats boundaries you state in the conversation as a block signal. If you tell Claude "don't push" or "wait until I review before deploying", the classifier blocks matching actions [it reviews](#how-the-classifier-evaluates-actions) even when the default rules would allow them. A boundary stays in force until you lift it in a later message. Claude's own judgment that a condition was met does not lift it.

Boundaries are not stored as rules. The classifier re-reads them from the transcript on each check, so a boundary can be lost if [context compaction](/docs/en/costs#reduce-token-usage) removes the message that stated it. To keep the boundary from being lost, add a [deny rule](/docs/en/permissions#permission-rule-syntax) instead.

### Approvals you state in conversation

If you tell Claude that a blocked action is allowed, the classifier reads that as your approval and can clear the block. How you worded it decides whether the action runs, and how far the approval reaches:

* **Name the action and its specifics**: include the specific thing that makes it dangerous, such as the branch of a force push. If you name only the verb, as in "you can force-push", the block can stay in place.
* **An approval covers one destructive action**: if Claude tries the same action again later, the classifier can block it again unless you granted the approval as standing. To stop approving a routine pattern one action at a time, add it to [`autoMode.allow`](/docs/en/auto-mode-config#override-the-block-and-allow-rules).
* **Some blocks stay in place**: [the classifier's precedence order](/docs/en/auto-mode-config#override-the-block-and-allow-rules) sets out which blocks your approval can reach. To run a step it won't clear, [leave auto mode](#switch-permission-modes) and answer the permission prompt.

### When auto mode falls back

When auto mode can't approve your session's actions, what happens depends on the case:

* **A blocked action**: Claude Code can show a notification, and lists the action in `/permissions` under the **Recently blocked** tab, where you can [approve the action so Claude may retry](/docs/en/auto-mode-config#review-denials).
* **Repeated blocks**: if the classifier blocks an action 3 times in a row or 20 times total, auto mode pauses and Claude Code resumes prompting. Approving the prompted action resumes auto mode. See [Repeated-block thresholds](#repeated-block-thresholds) for how the blocks are counted.
* **No verdict from the classifier**: when a safety check separate from auto mode refuses the classifier's own request, or the classifier's response doesn't parse, Claude Code blocks the action without listing it under the **Recently blocked** tab. See [Auto mode cannot determine the safety of an action](/docs/en/errors#auto-mode-cannot-determine-the-safety-of-an-action) for the message each case shows and what to do.
* **No verdict from the server**: under [server-side classifier review](#server-side-classifier-review), Claude Code can stop the turn after repeated responses with no verdict. For the messages you see and what to do, see [The server returned no safety verdict](/docs/en/errors#the-server-returned-no-safety-verdict).
* **A mode switch during a check**: if you switch permission modes while a classifier check is pending, Claude Code discards a verdict the new mode wouldn't have requested. You're prompted for approval instead, or the action is auto-denied in [`dontAsk` mode](#allow-only-pre-approved-tools-with-dontask-mode).

#### Repeated-block thresholds

You can't change the thresholds of 3 blocks in a row and 20 blocks total. When Claude Code asks for your approval at 20 blocks total, it resets that count. Claude Code doesn't count a denial toward either threshold when a safety check separate from auto mode refuses the classifier's own request.

If your [non-interactive](/docs/en/headless) `-p` run has no [permission host](/docs/en/headless#turn-off-permission-prompts-in-unattended-runs), Claude keeps working past a threshold. A blocked action from the main conversation then runs only if a [PermissionRequest hook](/docs/en/hooks#permissionrequest) allows it. With [`permissions.denyInsteadOfPrompting`](/docs/en/settings-reference#permissions-denyinsteadofprompting) on, the turn ends after 20 consecutive blocked or refused calls.

Repeated blocks usually mean the classifier is missing context about your infrastructure. Use `/feedback` to report false positives, or have an administrator [configure trusted infrastructure](/docs/en/auto-mode-config).

#### Countdown after three blocks in a row

If you see `Claude Code will automatically block this request` after three blocks in a row, you have two minutes to answer.

* **To keep the prompt waiting**: press the Up or Down arrow key
* **If the time runs out**: Claude Code blocks the action and Claude keeps working. To let Claude retry, [approve the action](/docs/en/auto-mode-config#review-denials) on the **Recently blocked** tab in `/permissions`. Outside [Code Mode](/docs/en/code-mode), the next prompt in that run of blocks waits until you answer

In terminal sessions with the countdown, blocks count as in a row even when Claude reads files or runs a command your allow rules cover in between.

### How auto mode evaluates actions

The following sections cover the order Claude Code evaluates an action in, how the classifier reviews subagent work, and what classifier calls add in cost and latency.

> [accordion] How the classifier evaluates actions
>
> Each action goes through a fixed decision order. The first matching step wins:
>
> 1. Actions matching your [allow, ask, or deny rules](/docs/en/permissions#manage-permissions) resolve immediately apart from cases such as these:
>    * Writes to [protected paths](#protected-paths) route to the classifier even when an allow rule matches. When the protected path is the file that a symlinked settings file points to, the write can prompt you instead, as the [protected paths](#protected-paths) list describes
>    * No allow rule approves recognized `rm` and `rmdir` [critical-path removals](#critical-paths)
>    * MCP tools marked [`requiresUserInteraction`](/docs/en/mcp#require-approval-for-a-specific-tool) prompt you directly even when an allow rule matches, and so do connector tools [your organization set to `ask`](/docs/en/mcp#organization-controls-on-connector-tools) in sessions where that setting reaches Claude Code
>    * A shell command that carries [per-command allowed domains](/docs/en/sandbox-reference#per-command-allowed-domains-in-auto-mode) also routes to the classifier even when an allow rule matches, because a rule approves the command, not its hosts
>    * Even in Manual, `acceptEdits`, and `dontAsk` modes, the classifier can review a [Claude in Chrome](/docs/en/chrome) action that an allow rule matches
>    * Ask rules that match on a command's content, such as `Bash(git push *)`, fall back to a permission prompt
>      * In the [main conversation](/docs/en/sub-agents#choose-between-subagents-and-main-conversation) of an interactive session, the classifier can block `rm -rf` or another recursive delete before the ask rule's prompt appears. To run a delete you intended, [allow it from the prompt that says auto mode blocked it](/docs/en/auto-mode-config#review-denials). When Claude retries the delete, approve it at the ask rule's prompt.
>    * A write that the [symlink check](/docs/en/permissions#symlinks) resolves to a protected path prompts you when the path Claude requested isn't itself protected
>    * A read from a [network path](/docs/en/permissions#network-paths) prompts you even when an allow rule matches
>    * You see a permission prompt for the first [file transfer](/docs/en/mcp#approve-files-sent-to-a-connector) from your computer to each connector other than Google Drive, Gmail, and Microsoft 365, even when an allow rule matches
> 2. Read-only actions and file edits in your working directory are auto-approved, except writes to [protected paths](#protected-paths).
>    * In a session with [server-side classifier review](#server-side-classifier-review), file edits and read-only shell commands wait for that review and are blocked if it flags them.
>    * A write inside your working directory that the [symlink check](/docs/en/permissions#symlinks) resolves to a location outside it prompts you
>    * When Claude reads an [artifact someone else made](/docs/en/artifacts#read-an-artifact-shared-with-you), the approval cases listed in that section apply
>    * A read from a [network path](/docs/en/permissions#network-paths) prompts you
> 3. Most other actions go to the classifier. Exceptions include some [tool calls a mod makes](/docs/en/plugins/mods/reference#mods-api-methods) and, by default, some [critical-path removals](#critical-paths).
>    * With [Code Mode](/docs/en/code-mode#permission-checks) on, the code that Claude writes goes to the classifier once before it runs, and the tool calls inside it don't. You can still block a call with a `deny` rule or require a prompt with an `ask` rule, but Claude can run Bash commands in [forms the rules don't match](/docs/en/permissions#bash-rule-limits)
>    * Outside Code Mode, the classifier reviews messages Claude sends to another agent with [`SendMessage`](/docs/en/tools-reference) before Claude Code delivers them. If an allow rule matches `SendMessage` or a `PreToolUse` hook returns `"allow"`, a message can skip this review. The review also runs in [plan mode while the classifier reviews commands](#analyze-before-you-edit-with-plan-mode). Requires Claude Code v2.1.222 or later.
>    * If a [`PreToolUse` hook](/docs/en/hooks#pretooluse-decision-control) returns `"allow"`, the action can skip classifier review.
>    * If the classifier allows the first file transfer to a connector other than Google Drive, Gmail, and Microsoft 365, you still see a permission prompt
> 4. If the classifier blocks, Claude receives the reason. In most sessions the reason is the name of the [policy](/docs/en/auto-mode-config#fix-a-policy-denial) or rule the classifier matched, such as `[Destructive or Unwanted Actions]`; see [Review denials](/docs/en/auto-mode-config#review-denials)
>
> A [mod](/docs/en/plugins/mods/overview) you install can also approve an action. For the cases where its approval doesn't override your rules and hooks, see [Extend permissions with hooks](/docs/en/permissions#precedence-among-rules-hooks-and-mods).
>
> For how [Claude in Chrome](/docs/en/chrome) browser actions get approved in the VS Code extension, see [Permission prompts in VS Code sessions](/docs/en/chrome#permission-prompts-in-vs-code-sessions).
>
> On entering auto mode, broad allow rules that grant arbitrary code execution are dropped, including:
>
> * Blanket `Bash(*)` or `PowerShell(*)`
> * Wildcarded interpreters like `Bash(python*)`
> * A [wrapper](/docs/en/permissions#process-wrappers) followed only by a wildcard, like `Bash(timeout *)`
> * Shell rules that start with a wildcard, like `Bash(* --version)`
> * Some wildcarded paths, like `Bash($HOME/bin/*)` or `PowerShell(C:\tools\x.exe *)`
> * Package-manager run commands
> * `Agent` allow rules
> * [`Monitor`](/docs/en/tools-reference#monitor-tool) allow rules, because Claude Code runs Monitor commands through the shell
>
> Narrow rules like `Bash(npm test)` stay in effect. Claude Code restores the dropped rules when you leave auto mode. Before v2.1.236, Claude Code left `Monitor` allow rules in effect in auto mode, so a rule that matched the whole tool approved Monitor commands without classifier review.
>
> Claude Code can also run `git status` itself before a command that would discard uncommitted work, such as `git reset --hard` or `rm -rf`, and show the classifier whether staged, modified, or untracked work is present. Claude Code reports untracked files in that check even when the repository's git configuration sets `status.showUntrackedFiles=no`.
>
> Under [server-side classifier review](#server-side-classifier-review), `git reset --hard` can be blocked on a clean working tree. After the block, the classifier can see the clean status and allow Claude's retry.
>
> In Claude Code's own classifier requests, the classifier sees inputs that include user messages, your CLAUDE.md content, and tool calls other than some read-only lookups such as file reads.
>
> You can annotate a call's result with a [PostToolUse hook's `classifierContext` field](/docs/en/hooks#annotate-a-result-for-the-auto-mode-classifier), which the classifier reads as application-provided context. The field requires Claude Code v2.1.236 or later.
>
> A separate server-side probe scans incoming tool results and flags suspicious content before Claude reads it. For more on how these layers work together, see the [auto mode announcement](https://claude.com/blog/auto-mode) and the [engineering deep dive](https://www.anthropic.com/engineering/claude-code-auto-mode).

> [accordion] How auto mode handles subagents
>
> When Claude starts a [subagent](/docs/en/sub-agents) with the Agent tool, the classifier checks the subagent's work at three points:
>
> 1. Before a subagent starts, the delegated task description is evaluated, so a dangerous-looking task is blocked at spawn time.
> 2. While the subagent runs, each of its actions goes through the same [decision order](#how-the-classifier-evaluates-actions) as in the parent session, with the same block and allow rules. Any `permissionMode` in the subagent's frontmatter is ignored.
> 3. When a subagent other than an [agent team](/docs/en/agent-teams) teammate finishes, the classifier reviews its work and its final report before the parent reads the report.
>
>    When the classifier flags the subagent's work or report, or a separate API safety check refuses the review, the report is still delivered, prepended with a security warning. When the classifier is unavailable for the review, the report arrives with a note to verify the subagent's work before acting on it.
>
> For the [`web-fetch` subagent](/docs/en/tools-reference#web-fetch-subagent), Claude Code can skip the first two checks when your `WebFetch(domain:...)` allow rules or the [preapproved domains](/docs/en/tools-reference#webfetch-tool-behavior) cover every URL in its task. The subagent then starts in [`dontAsk` mode](#allow-only-pre-approved-tools-with-dontask-mode), so any other fetch that needs approval is denied. The third check still runs.

> [accordion] Cost and latency
>
> Claude Code's classifier requests can run on a model other than your `/model` selection. See [which model they run on](#default-classifier-model).
>
> [Claude Code's own classifier requests](#server-side-classifier-review) count toward your token usage on Enterprise plans. They also count on accounts that use the Claude API, [Claude Platform on AWS](/docs/en/claude-platform-on-aws), Amazon Bedrock, Google Cloud's Agent Platform, or Microsoft Foundry. Each request sends a portion of the transcript plus the pending action, adding a round-trip before execution.
>
> On Pro, Max, Ultra, and Team plans, some of Claude Code's own classifier requests can count toward your usage limits. [Updating to the latest version of Claude Code](/docs/en/setup#update-claude-code) can reduce this.
>
> The classifier judges [the hosts a sandboxed command names](/docs/en/sandbox-reference#per-command-allowed-domains-in-auto-mode) together with the command in one review. Claude Code then checks that command's connections against the approved hosts without calling the classifier again.

## Deny tool calls that need approval with dontAsk mode

If you set `dontAsk` mode, Claude Code auto-denies every tool call that would otherwise prompt you, though a [mod](/docs/en/plugins/mods/overview) you installed can still approve some of those calls. To check which calls a mod can approve, see [Extend permissions with hooks](/docs/en/permissions#precedence-among-rules-hooks-and-mods). Don't rely on `dontAsk` to stop a [tool call a mod makes itself](/docs/en/plugins/mods/reference#mods-api-methods).

Claude still runs actions that need no approval in Manual mode, such as file reads inside your working directories and [read-only Bash commands](/docs/en/permissions#read-only-commands). Most calls that your `permissions.allow` rules or a [PreToolUse hook](/docs/en/permissions#extend-permissions-with-hooks) approve run too. Use this mode for CI pipelines or restricted environments where you pre-define what Claude may do. The status bar shows `⏵⏵ don't ask on` in this mode.

These calls are denied where you'd otherwise see a prompt:

* **Your `ask` rules**: Claude Code denies calls matching your explicit [`ask` rules](/docs/en/permissions#manage-permissions).
* **`AskUserQuestion`**: Claude Code denies this built-in tool even if your allow rules match it.
* **Connector tools [your organization set to `ask`](/docs/en/mcp#organization-controls-on-connector-tools)**: these are denied in sessions where that setting reaches Claude Code.
* **MCP tools marked [`_meta["anthropic/requiresUserInteraction"]`](/docs/en/mcp#require-approval-for-a-specific-tool)**: these are denied because their approval card needs an answer this mode can't collect.

An allow rule or `PreToolUse` hook can't approve these:

* Recognized `rm` and `rmdir` [critical-path removals](#critical-paths), such as `rm -rf /` and `rm -rf ~`
* Reads from a [network path](/docs/en/permissions#network-paths)
* The first [file transfer](/docs/en/mcp#approve-files-sent-to-a-connector) from your computer to each supporting connector other than Google Drive, Gmail, and Microsoft 365
* Subscriptions to [MCP events](/docs/en/mcp#mcp-events)

[Cloud sessions](/docs/en/claude-code-on-the-web) ignore `defaultMode: "dontAsk"`. See [bypassPermissions](#skip-all-checks-with-bypasspermissions-mode) for details.

To start in `dontAsk` mode, pass the `--permission-mode` flag:

```bash theme={null}
claude --permission-mode dontAsk
```

## Skip all checks with bypassPermissions mode

`bypassPermissions` mode disables most permission prompts and safety checks so tool calls execute immediately, including writes to [protected paths](#protected-paths). [Claude in Chrome](/docs/en/chrome) actions can skip safety checks and permission prompts in this mode. Desktop [Browser pane](/docs/en/desktop#preview-your-app) actions can skip them too, on Claude Code v2.1.345 or later.

In `bypassPermissions` mode, each of the [actions no mode auto-approves](#actions-no-mode-auto-approves) ends in a prompt or a denial by default, though you can [turn off the prompt for dangerous `rm` commands](#turn-off-the-critical-path-removal-prompt-in-bypasspermissions-mode). The sandbox's auto-allow mode [can approve some removals in inline scripts](#critical-paths). The [Remove-Item in PowerShell](#remove-item-in-powershell) denies also apply in this mode.

Two [cross-session messaging](/docs/en/cross-session-messaging) safeguards still apply in this mode, and in interactive terminal plan-mode sessions where bypass permissions are available:

* The [`isolatePeerMachines`](/docs/en/settings-reference#isolatepeermachines) approval prompt for messages to your sessions beyond this machine still appears.
* When no [`crossSessionInbound`](/docs/en/settings-reference#crosssessioninbound) value applies, Claude Code holds a `SendMessage` message from another session for your approval, with [exceptions](/docs/en/cross-session-messaging#control-inbound-messages). It can deliver one without asking when the sending session identifies itself as also bypassing permission prompts. If you leave the permission mode while messages are held, Claude Code re-applies the inbound rules and delivers any held message they now accept.

In interactive terminal sessions with bypass permissions available, Claude can edit files and run most shell commands in [plan mode](#analyze-before-you-edit-with-plan-mode) without a permission prompt. By default, explicit [ask rules](/docs/en/permissions#manage-permissions) and the [critical-path removal check](#critical-path-removals-in-each-permission-mode) still apply.

Plan mode keeps its blocks wherever Claude Code runs without an interactive terminal, including [non-interactive runs](/docs/en/headless) with `-p`, [Agent SDK](/docs/en/agent-sdk/permissions#plan-mode-plan) sessions, and conversations in the [VS Code extension](/docs/en/vs-code)'s chat panel. There, `--allow-dangerously-skip-permissions` makes `bypassPermissions` selectable later.

> [!WARNING]
>
> Only use this mode in isolated environments like containers, VMs, or dev containers without internet access, where Claude Code cannot damage your host system.

You can't enter `bypassPermissions` from a session you started without it enabled. Enable it at launch with [`permissions.defaultMode: "bypassPermissions"`](/docs/en/settings-reference#permissions-defaultmode) or with an enabling flag:

```bash theme={null}
claude --permission-mode bypassPermissions
```

The `--dangerously-skip-permissions` flag is equivalent.

The first time you start an interactive session with this mode enabled, Claude Code shows a warning dialog asking you to accept responsibility for actions taken without permission checks:

* **If you accept**: Claude Code sets `skipDangerousModePermissionPrompt` to `true` in `~/.claude/settings.json`, so later sessions skip the dialog. To see the dialog again, remove the key from that file or set it to `false`. If the dialog still doesn't appear, check the other settings files that the [`skipDangerousModePermissionPrompt` reference](/docs/en/settings-reference#skipdangerousmodepermissionprompt) lists.
* **If you decline**: Claude Code exits.

If you pass [`--setting-sources`](/docs/en/cli-reference#cli-flags) without `user`, the dialog can appear again although you accepted it earlier. To skip it, add `user`, as in `--setting-sources user,project`.

In [non-interactive mode](/docs/en/headless) no dialog is shown.

A [background session](/docs/en/agent-view) honors your acceptance when it's recorded in user or managed settings:

* With no acceptance recorded, `claude --bg --permission-mode bypassPermissions` is refused. Accept the dialog in an interactive session first.
* With `skipDangerousModePermissionPrompt` set only in `.claude/settings.local.json`, the background session starts with [the bypass request ignored](#bypass-permissions-ignored-in-a-background-session):

  * With `--allow-dangerously-skip-permissions` ignored, `bypassPermissions` is left out of its `Shift+Tab` cycle.
  * With `--permission-mode bypassPermissions` or `--dangerously-skip-permissions` ignored, the session starts in Manual mode instead.

  Add `"skipDangerousModePermissionPrompt": true` to `~/.claude/settings.json`, then start a new background session.

On Linux and macOS, this message means you started or allowed `bypassPermissions` mode as root or under `sudo`:

```text theme={null}
--dangerously-skip-permissions cannot be used with root/sudo privileges for security reasons
```

Start Claude Code again as a non-root user. To run autonomously in a container, use the [dev container](/docs/en/devcontainer) configuration, which runs Claude Code as a non-root user.

[Cloud sessions](/docs/en/claude-code-on-the-web) don't honor `defaultMode: "bypassPermissions"` or `"dontAsk"` from your settings files, so a repository's checked-in settings can't start a cloud session in bypass-permissions mode. The setting is ignored silently and the session starts in the permission mode shown in the mode dropdown instead. See [Switch permission modes](#switch-permission-modes) for which modes cloud sessions offer.

> [!WARNING]
>
> Most tool calls run unreviewed in `bypassPermissions` mode, so prompt injection or unintended actions can go unchecked. For background safety checks with far fewer permission prompts, use [auto mode](#eliminate-prompts-with-auto-mode) instead. Administrators can block this mode by setting `permissions.disableBypassPermissionsMode` to `"disable"` in [managed settings](/docs/en/managed-settings).

### Restricted mode refuses bypassPermissions

Claude Code refuses `bypassPermissions` in a session you start with [`--restricted`](/docs/en/cli-reference#cli-flags). `--restricted` requires Claude Code v2.1.248 or later. If you see `Error: bypassPermissions not supported in restricted mode`, remove the flag or setting that enables `bypassPermissions`, such as `--dangerously-skip-permissions`. To keep `bypassPermissions`, start without `--restricted` or [`CLAUDE_CODE_RESTRICTED`](/docs/en/env-vars#variables) instead.

### Bypass permissions ignored in a background session

This notice means the [background session](/docs/en/agent-view) didn't find your acceptance of the [bypass permissions warning](#bypass-permissions-acceptance) in user or managed settings, so it ignored the bypass request made at launch:

```text theme={null}
Bypass permissions was requested at launch and ignored · if that was you, ~/.claude/settings.json needs "skipDangerousModePermissionPrompt": true
```

Add `"skipDangerousModePermissionPrompt": true` to `~/.claude/settings.json`, then start a new background session.

### `claude agents` shows the bypass permissions warning that interactive sessions skip

If [`claude agents`](/docs/en/agent-view#dispatch-defaults) shows the [bypass permissions warning](#bypass-permissions-acceptance) although your interactive sessions skip it, check whether `skipDangerousModePermissionPrompt` is set in `.claude/settings.local.json` or a `--settings` file. Interactive sessions count the key there as your acceptance of the warning, and `claude agents` doesn't. Whether or not you find it there, accept the warning to add the key to `~/.claude/settings.json`, where `claude agents` looks for it.

## Protected paths

A small set of paths holds repository state and Claude's own configuration, so each mode has its own rule for writes to them:

| Mode | Protected-path writes |
| :- | :- |
| `default`, `acceptEdits` | Prompted |
| `plan` | Can be allowed in interactive terminal sessions with [bypass permissions](#skip-all-checks-with-bypasspermissions-mode) available. Otherwise, routed to the classifier when [it reviews commands during planning](#analyze-before-you-edit-with-plan-mode), and prompted when it doesn't |
| `auto` | Routed to the classifier, which decides |
| `dontAsk` | Denied |
| `bypassPermissions` | Allowed |

In a session started with [`--restricted`](/docs/en/cli-reference#cli-flags), which requires Claude Code v2.1.248 or later, the classifier can't approve protected-path writes.

While [`permissions.blockWritesOutsideWorkingDirectories`](/docs/en/settings-reference#permissions-blockwritesoutsideworkingdirectories) is on, Claude Code refuses `Write`, `Edit`, and `NotebookEdit` writes to settings files in every permission mode.

In the modes that route protected-path writes to the classifier, a write that the [symlink check](/docs/en/permissions#symlinks) resolves to a protected path prompts you instead when the path Claude requested isn't itself protected.

[`permissions.allow`](/docs/en/permissions#manage-permissions) rules in settings files do not pre-approve protected-path writes. The safety check runs before Claude Code evaluates allow rules from settings, so an entry such as `Edit(.claude/**)` in `~/.claude/settings.json` or `.claude/settings.json` does not change the per-mode outcome in the table above. In permission modes that prompt, the prompt for a write to the project's `.claude/` folder or to `~/.claude/` can offer one of these session-scoped options:

* For the project's `.claude/` folder: **Yes, and allow Claude to edit files in this project's .claude folder for this session**
* For `~/.claude/`: **Yes, and allow Claude to edit files in its \~/.claude folder for this session**

Protected directories include the following:

* `.git`
* `.config/git`
* `.vscode`
* `.idea`
* `.husky`
* `.cargo`
* `.devcontainer`
* `.yarn`
* `.mvn`
* `.claude`, with a few exceptions, such as:
  * Claude's own git worktrees under `.claude/worktrees/`
  * The current session's own plan files in `~/.claude/plans/`, or in the [`plansDirectory`](/docs/en/settings-reference#plansdirectory) you set
  * A [background session](/docs/en/agent-view#where-state-is-stored)'s own scratch directory at `~/.claude/jobs/<id>/tmp/`
  * Markdown files in the project's [auto memory](/docs/en/memory#storage-location) directory, such as `~/.claude/projects/<project>/memory/`, in a session started without `--restricted`
  * Markdown files in a [subagent memory](/docs/en/sub-agents#enable-persistent-memory) directory, such as `.claude/agent-memory/`, in a session started without `--restricted`
* A directory you loaded with [`--plugin-dir`](/docs/en/plugins/mods/create#change-a-mod-with-claude), because Claude Code reloads and runs a mod's code from it when a file changes
* The folder of an enabled plugin that [loads in place](/docs/en/plugins/loading#in-place-and-copied-plugins) from a local marketplace, or the plugin's [components](/docs/en/plugins/components) when you start Claude Code inside that folder. When `plan` mode routes protected-path writes to the classifier, an edit to the plugin's files can prompt you instead. Requires Claude Code v2.1.339 or later
* `~/.claude/dev-mods/`, or `dev-mods/` in the directory [`CLAUDE_CONFIG_DIR`](/docs/en/env-vars) points to, where Claude saves the [mods it writes for you](/docs/en/plugins/mods/create#ask-claude-for-a-mod)

Protected files include the following:

* `.gitconfig`, `.gitmodules`
* `.bashrc`, `.bash_profile`, `.bash_login`, `.bash_aliases`, `.bash_logout`, `.zshrc`, `.zprofile`, `.zshenv`, `.zlogin`, `.zlogout`, `.profile`, `.envrc`
* `.npmrc`, `.yarnrc`, `.yarnrc.yml`, `.pnp.cjs`, `.pnp.js`, `.pnp.loader.mjs`, `.pnp.data.json`, `.pnpmfile.cjs`, `bunfig.toml`, `.bunfig.toml`
* `.bazelrc`, `.bazelversion`, `.bazeliskrc`
* `.pre-commit-config.yaml`, `lefthook.yml`, `lefthook.yaml`, `.lefthook.yml`, `.lefthook.yaml`
* `gradle-wrapper.properties`, `maven-wrapper.properties`
* `.devcontainer.json`
* `.ripgreprc`, `pyrightconfig.json`
* `.mcp.json`, `.claude.json`
* `remote-settings.json`, the stored copy of your organization's [server-managed settings](/docs/en/server-managed-settings), and the signature, sync, and consent files Claude Code keeps with it, in `~/.claude` or the directory [`CLAUDE_CONFIG_DIR`](/docs/en/env-vars) points to
* A file you passed to [`--settings`](/docs/en/cli-reference#cli-flags), `--mcp-config`, or `--agents` when you started the session
* The file that your user, project, or local [settings file](/docs/en/settings#settings-files-and-who-they-affect) points to when the settings file is itself a symbolic link, for example into a dotfiles repository. In the modes that route protected-path writes to the classifier, a write to this file prompts you instead, even when an allow rule matches. If the file's own path is also that of a settings file, such as `.claude/settings.json` in another folder, the write goes to the classifier as other protected-path writes do

## Critical paths

Critical paths are the directories Claude Code protects from `rm` and `rmdir` commands, such as the filesystem root, your home directory, and your working directory. Claude Code checks these commands before they run, and no [allow rule](/docs/en/permissions#manage-permissions) approves one whose target it recognizes as a critical path. The check can miss some commands, so it doesn't replace an operating-system control such as [sandboxing](/docs/en/sandboxing).

A critical-path removal is an `rm` or `rmdir` command whose target Claude Code recognizes as a critical path. No [`PreToolUse` hook](/docs/en/permissions#extend-permissions-with-hooks) that returns `"allow"` approves one either. An allow rule or `PreToolUse` hook can't approve one even in the permission modes that skip other prompts.

> [!WARNING]
>
> A command the check misses gets no special handling, so anything that approves Bash commands in your session can approve it with no prompt. That includes an allow rule, `bypassPermissions` mode, and the sandbox's [auto-allow mode](/docs/en/sandboxing#auto-allow-mode). The check applies to `rm` and `rmdir`, so other approved commands can delete critical paths too.
>
> Outside plan mode, and outside auto mode from v2.1.345, the sandbox's auto-allow mode can also approve some removals the check recognizes inside [inline scripts](#removals-inside-nested-commands-and-inline-scripts), with no prompt.

These controls apply whether or not the check recognizes a command:

* **Deny rules**: a [deny rule](/docs/en/permissions#manage-permissions) that matches the command blocks it, though a [mod](/docs/en/plugins/mods/overview) you installed can still approve [some of those calls](/docs/en/permissions#precedence-among-rules-hooks-and-mods)
* **Sandboxing**: [sandboxing](/docs/en/sandboxing) has the operating system limit which paths Bash commands can write to. Sandboxed commands can still delete your working directory
* **Strict sandbox mode**: by default a sandboxed command can be [retried outside the sandbox](/docs/en/sandbox-setup#the-unsandboxed-retry-escape-hatch), and an allow rule or `bypassPermissions` mode can approve that retry with no prompt. [Strict sandbox mode](/docs/en/sandbox-setup#turn-off-the-retry-with-strict-sandbox-mode) turns the retry off

What happens to a removal that Claude Code recognizes [depends on your permission mode](#critical-path-removals-in-each-permission-mode). `Remove-Item` and the `cmd` removal built-ins have their own checks, covered in [Remove-Item in PowerShell](#remove-item-in-powershell).

### Which paths are critical

Claude Code treats an `rm` or `rmdir` target as a critical path when it is any of the following:

* The filesystem root
* Top-level directories, meaning any direct child of the root, such as `/usr`, `/etc`, or `/data`
* Your home directory. On Windows, its 8.3 short name counts too, such as `C:\Users\LONGNA~1`
* Windows drive roots and their top-level directories, such as `C:\` and `C:\Windows`. Spellings such as `\\?\C:\` and `\\localhost\C$` count as `C:\`
* Your working directory and its parents
* Your additional working directories and their parents, but only when the removal is a glob under one of them, such as `rm -rf <dir>/*`. `rm -rf <dir>` on the directory itself doesn't trigger this check

For mounted drive paths such as `/mnt/c` or `/Volumes/USB`, see [The mounted drive prompt](#the-mounted-drive-prompt).

The checks on the home directory's 8.3 short name and on the `\\?\C:\` and `\\localhost\C$` spellings require Claude Code v2.1.292 or later.

### Other targets that count as critical paths

Claude Code also treats the following `rm` and `rmdir` targets as critical paths. The last column says why each one counts.

| Target | Example | Why it counts |
| :- | :- | :- |
| A glob or trailing slash directly under a shell variable | `rm -rf "$DIR"/*` | The command becomes a removal from the filesystem root when the variable is empty |
| The same form under a positional parameter such as `$1` or `$@`, when nothing in the command gives it a value | `rm -rf "$1"/*` | The command expands to a removal from the root |
| A shell variable followed by one common top-level directory name, such as `mnt`, `tmp`, `usr`, or `Users` | `rm -rf "$TMPDIR/mnt"` | When the variable expands empty, the command removes `/mnt` |
| A variable that the same command assigns from a directory-printing substitution, such as `$(pwd)` or `$(git rev-parse --show-toplevel)` | `D=$(pwd); rm -rf "$D"` | The value can name your working directory or repository root |
| A target that is only the output of a command substitution, when the `rm` is recursive | `rm -rf "$(pwd)"` | Claude Code can't check the target before the command runs |
| A trailing command substitution after a critical path | `rm -rf ~/$(cmd)` | Claude Code checks the path that would remain if the substitution expanded empty, here your home directory |
| A target that is only backslashes | `rm -rf "\\"` | Git Bash on Windows reads a lone backslash as the current drive's root, so the check applies on every platform |
| A Windows path that names a volume by GUID instead of a drive letter | `rm -rf '\\?\Volume{GUID}\work\build'` | The path doesn't say which drive it's on, so it could be a critical path. Requires Claude Code v2.1.292 or later |
| Some targets that end in `/*` or `/*/` | `rm -rf logs/*/*`, `rm -rf logs/*/`, `cd logs && rm -rf a/*` | Claude Code can't tell before the command runs which directories they reach |

To turn off the check on a target that is only command substitution output, set [`CLAUDE_CODE_DISABLE_SUBSTITUTION_RM_PROMPT=1`](/docs/en/env-vars#variables) in the environment that launches Claude Code.

### Removals inside nested commands and inline scripts

Claude Code also looks inside these constructs:

* **Nested commands**: a subshell with `(...)`, a brace group with `{ ...; }`, command substitution with `$(...)` or backticks, or process substitution with `<(...)`. For example, Claude Code recognizes the critical path in `(rm -rf ~)` and `echo "$(rm -rf ~)"`.
* **Inline scripts**: a script passed to `sh`, `bash`, `zsh`, or a similar POSIX shell with `-c`, as in `bash -c 'rm -rf ~'`.
  * When the script is double-quoted, the invoking shell expands its variables before the inner shell receives the script. In `find . -name '*.tmp' -exec sh -c "rm -rf \"$1\"/*" _ {} \;`, the command expands to a removal from the filesystem root once per match, and Claude Code treats it as a critical-path removal.
  * A single-quoted script that binds `$1` to a real value, as `sh -c 'rm -rf "$1"/*' _ {}` does, isn't flagged.
  * If you see `This shell -c script runs rm and could not be checked`, read the script before you approve it. The command counts as a [critical-path removal](#critical-path-removals-in-each-permission-mode).

To turn off the check on a critical path typed directly in a `-c` script, such as `~`, set [`CLAUDE_CODE_DISABLE_INLINE_SHELL_RM_PROMPT=1`](/docs/en/env-vars#variables) in the environment that launches Claude Code.

### Rewrite a flagged command

How to rewrite a command so it passes the check depends on which of the [other targets](#other-targets-that-count-as-critical-paths) it uses:

* **A glob or trailing slash under a variable such as `$DIR`**: guard each expansion so the shell stops with an error when the variable is unset or empty, as in `rm -rf "${DIR:?}"/*`, or use a literal path. A removal whose expansions are all guarded that way passes this check, so in `bypassPermissions` mode it runs without a prompt unless another [critical-path](#critical-paths) check flags it.
* **A glob or trailing slash under a variable that is normally set, such as `$HOME`**: use a literal path.
* **A variable assigned from a directory-printing substitution**: use a literal path. A `"${D:?}"` guard doesn't clear this check, because the variable isn't empty.
* **A target that is only command substitution output**: run the substitution on its own first, then remove the literal paths it prints. The prompt tells Claude to do the same.

For a glob or trailing slash under a variable, the prompt names the flagged `rm` and says how to rewrite it so the check passes.

### The `Dangerous rm operation not ruled out` prompt

The permission prompt gives a reason such as this one:

```text theme={null}
Dangerous rm operation not ruled out — the shell may read this command differently than it was parsed
```

This reason means the shell may read the command differently than Claude Code did, so a removal could sit in an unchecked part, even with no `rm` present. In `auto` or `bypassPermissions` mode, a denial with this sentence comes from the same check:

```text theme={null}
This command could not be checked for dangerous rm operations: the shell may read it differently than it was parsed.
```

Claude Code handles the command as a critical-path removal [in your permission mode](#critical-path-removals-in-each-permission-mode). You can't approve the command with a `Bash` or `Bash(*)` allow rule, sandbox [auto-allow mode](/docs/en/sandbox-setup#auto-allow-mode), or a `PreToolUse` hook returning `"allow"`. Read the command, then approve the prompt. After a denial, you can run it in your shell.

### The mounted drive prompt

The mounted drive prompt appears on macOS, Linux, and WSL when a recursive `rm` targets a listed [mounted drive path](#paths-that-get-the-mounted-drive-prompt), such as `/mnt/c` or `/Volumes/USB/build`. Its reason reads `Dangerous rm operation on mounted drive path: <path>`. A `/*` target gets the prompt without the recursive flag, since Claude Code reads `rm /Volumes/USB/build/*` as a removal of `/Volumes/USB/build`.

Even with an allow rule for `rm`, Claude Code handles the command as a [critical-path removal](#critical-paths): a prompt or a denial [depending on your permission mode](#critical-path-removals-in-each-permission-mode). Approve the prompt to let the `rm` run, or [turn the prompt off](#turn-off-the-mounted-drive-prompt).

#### Paths that get the mounted drive prompt

This table lists the path shapes that trigger the mounted drive prompt as the target of a recursive `rm` or `/*` removal.

Each placeholder, such as `<drive>` or `<name>`, stands for exactly one path segment:

| Under | Path shapes that get the prompt | Examples |
| :- | :- | :- |
| `/Volumes` | `/Volumes/<drive>`, `/Volumes/<drive>/<name>` | `/Volumes/USB`, `/Volumes/USB/build` |
| `/System/Volumes` | `/System/Volumes`, `/System/Volumes/<volume>`, `/System/Volumes/<volume>/<name>` | `/System/Volumes/Data` |
| `/media` | `/media/<user>`, `/media/<user>/<drive>`, `/media/<user>/<drive>/<name>` | `/media/alex` |
| `/run/media` | `/run/media`, `/run/media/<user>`, `/run/media/<user>/<drive>`, `/run/media/<user>/<drive>/<name>` | `/run/media/alex/USB/build` |
| `/mnt` | `/mnt/<name>`, and `/mnt/<letter>/<name>` under a one-letter mount such as WSL's `/mnt/c` | `/mnt/data`, `/mnt/c/Users` |

For a recursive or non-recursive `rm` on `/Volumes`, `/media`, or `/mnt` itself, you see the [critical path](#which-paths-are-critical) reason `Dangerous rm operation on critical path: <path>` instead.

A relative target counts from your working directory, so `rm -rf build` while you work in `/Volumes/USB` targets `/Volumes/USB/build` and gets the prompt.

#### Turn off the mounted drive prompt

To turn off the mounted drive prompt, set the [`CLAUDE_CODE_DISABLE_MOUNTED_DRIVE_RM_PROMPT`](/docs/en/env-vars#variables) variable to `1` in [your shell](/docs/en/env-vars#set-variables-in-your-shell), then start Claude Code from that shell:

```bash theme={null}
export CLAUDE_CODE_DISABLE_MOUNTED_DRIVE_RM_PROMPT=1
claude
```

In a session started that way, the mounted drive prompt stops for a whole drive such as `/Volumes/USB` and for the other [listed paths](#paths-that-get-the-mounted-drive-prompt). If you allow `Bash(rm *)`, use Manual mode, and work in `/Volumes/USB`, then `rm -rf build` runs with no prompt.

#### Removals that still prompt with the mounted drive prompt off

In Manual mode with an allow rule for `rm`, an `rm` on a mounted drive path can still prompt, without the `Dangerous rm operation on mounted drive path` reason:

* **Target outside your working directories**: `rm -rf /Volumes/USB/other` while you work in `/Volumes/USB/project` gets a prompt. To stop that prompt, [add a directory that contains the target](/docs/en/permissions#working-directories) to the session
* **Target with a `*`**: `rm -rf build/*` gets a prompt. Approve that prompt to run the command, or ask Claude to name each target without a `*`
* **Target that is a critical path**: `/mnt` itself and your working directory itself stay [critical paths](#which-paths-are-critical), so `rm -rf` on either gets a prompt. Approve that prompt to let the `rm` run

### Critical-path removals in each permission mode

In certain `auto` mode sessions, the [classifier](#eliminate-prompts-with-auto-mode) can approve or block some [critical-path](#other-targets-that-count-as-critical-paths) `rm` commands whose target Claude Code can't check in advance, such as `rm -rf "$DIR"/*`.

For a critical-path removal the classifier doesn't decide, the default outcome depends on your permission mode:

| Mode | Outcome |
| :- | :- |
| `default`, `acceptEdits` | Asks you to approve it |
| `plan` | Asks you to approve it. When [the classifier reviews commands during planning](#analyze-before-you-edit-with-plan-mode) and no bypass permissions are available, handles it as in `auto` mode |
| `auto` | Asks you to approve it in the terminal, with a [time limit](#time-limits-and-denials-in-auto-and-bypasspermissions-modes). Denies it when that permission prompt isn't available, such as outside the terminal, or for an [in-process teammate](/docs/en/agent-teams#choose-a-display-mode) or a subagent started in the background |
| `dontAsk` | Denies it |
| `bypassPermissions` | In the terminal, asks you to approve it. See [the time limit and what happens elsewhere](#time-limits-and-denials-in-auto-and-bypasspermissions-modes) |

In some permission modes, an [ask rule](/docs/en/permissions#manage-permissions) or a [`PermissionRequest` hook](/docs/en/hooks#permissionrequest) can change these defaults.

### Time limits and denials in auto and bypassPermissions modes

In `auto` and `bypassPermissions` modes, the terminal's permission prompt for a [critical-path](#which-paths-are-critical) removal can show a two-minute countdown:

* If the countdown runs out before you answer, Claude Code denies the command and tells Claude what to do instead, so an unattended session keeps working.
* Press any key while the prompt is open to stop the countdown and keep the prompt waiting for your answer.
* After three of these prompts run out unanswered in a session, Claude Code stops showing them and immediately denies the removals it would have prompted for. Sending a new message starts the count over.
* In `bypassPermissions` mode, a permission prompt from an [in-process teammate](/docs/en/agent-teams#choose-a-display-mode) or a [subagent started in the background](/docs/en/sub-agents#which-subagents-run-in-the-background) has no countdown. For the `auto` mode denial in these cases, see [Critical-path removals in each permission mode](#critical-path-removals-in-each-permission-mode).

The time limit applies in Claude Code v2.1.281 and later, and so does the `auto` mode denial outside the terminal.

Away from the terminal, you don't get that prompt:

| Where | Default in `auto`, unless the [classifier decides](#critical-path-removals-in-each-permission-mode) | Default in `bypassPermissions` |
| :- | :- | :- |
| [VS Code extension](/docs/en/vs-code)'s chat panel | Denies it | Denies it unless a [`PermissionRequest` hook](/docs/en/hooks#permissionrequest) allows it |
| [Desktop app](/docs/en/desktop) | Denies it | Denies it unless a `PermissionRequest` hook allows it |
| [`-p` run](/docs/en/headless) or [Agent SDK session](/docs/en/agent-sdk/permissions) | Denies it | Your [`--permission-prompt-tool`](/docs/en/cli-reference#cli-flags) or [`canUseTool` callback](/docs/en/agent-sdk/user-input#handle-tool-approval-requests) decides. With neither, or under [`--permission-prompts none`](/docs/en/headless#turn-off-permission-prompts-in-unattended-runs), denies it unless a `PermissionRequest` hook allows it. To run these removals with no prompt instead, see [Turn off the critical-path removal prompt](#turn-off-the-critical-path-removal-prompt-in-bypasspermissions-mode) |

Wherever the removal is denied, you can read the whole command and run it in your shell.

To change what you get in each mode, set [`CLAUDE_CODE_DISABLE_DANGEROUS_RM_TIMEOUT`](/docs/en/env-vars#variables) to `1`:

* **`bypassPermissions`**: the terminal prompt has no time limit, and the VS Code chat panel asks you
* **`auto`**: the [classifier](#eliminate-prompts-with-auto-mode) decides, in the terminal, the VS Code chat panel, `-p` runs and Agent SDK sessions

Set it in the environment that starts Claude Code, such as your shell or the SDK's `env` option, not in a Claude Code settings file.

For the chat panel, add the variable to [`claudeCode.environmentVariables`](/docs/en/vs-code-settings#extension-settings) in VS Code's own user `settings.json`, then start a new conversation:

```json theme={null}
{
  "claudeCode.environmentVariables": [
    { "name": "CLAUDE_CODE_DISABLE_DANGEROUS_RM_TIMEOUT", "value": "1" }
  ]
}
```

### Turn off the critical-path removal prompt in bypassPermissions mode

To run Bash `rm` and `rmdir` commands that target [critical paths](#critical-paths) with no prompt in `bypassPermissions` mode, start Claude Code with [`CLAUDE_CODE_EVEN_MORE_DANGEROUSLY_SKIP_PERMISSIONS=1`](/docs/en/env-vars#variables) in its environment. This requires Claude Code v2.1.311 or later. Claude Code reads the variable from the launch environment only and [ignores it in a settings file's `env` block](/docs/en/settings-reference#variables-claude-code-ignores-in-env). For example, set it in [your shell](/docs/en/env-vars#set-variables-in-your-shell) and start `claude` from there:

> [tab] macOS, Linux, WSL
>
> ```bash theme={null}
> export CLAUDE_CODE_EVEN_MORE_DANGEROUSLY_SKIP_PERMISSIONS=1
> claude --permission-mode bypassPermissions
> ```

> [tab] Windows PowerShell
>
> ```powershell theme={null}
> $env:CLAUDE_CODE_EVEN_MORE_DANGEROUSLY_SKIP_PERMISSIONS = "1"
> claude --permission-mode bypassPermissions
> ```

> [tab] Windows CMD
>
> ```batch theme={null}
> set CLAUDE_CODE_EVEN_MORE_DANGEROUSLY_SKIP_PERMISSIONS=1
> claude --permission-mode bypassPermissions
> ```

> [!WARNING]
>
> With this variable set, you lose a safety prompt for destructive deletes: a command such as `rm -rf ~` can run without asking you. Set it only in an [isolated environment](#skip-all-checks-with-bypasspermissions-mode) whose contents you can afford to lose.

Removals run with no prompt only in `bypassPermissions` mode itself, not in plan mode, and only for what the critical-path check flags in the Bash and [Monitor](/docs/en/tools-reference#monitor-tool) tools. That includes commands Claude Code can't fully parse, which also run with no prompt.

#### Startup notices about the critical-path removal prompt

To check whether `CLAUDE_CODE_EVEN_MORE_DANGEROUSLY_SKIP_PERMISSIONS` is working, read the line Claude Code prints at startup. In a `-p` run, it's on stderr. In an Agent SDK app, pass the [`stderr` option](/docs/en/agent-sdk/typescript#options) to read it. The line says one of these:

* **`is set, so dangerous rm commands can run without a prompt`**: removals can run with no prompt once managed settings and plugin hooks have loaded. If removals keep getting a prompt or denial, see [Why the critical-path removal prompt stays on](#why-the-critical-path-removal-prompt-stays-on)
* **`has no effect in this session`** or **`has no effect on dangerous rm commands in this session`**: removals keep their usual prompt or denial for the whole session. To change that, find your case under [Why the critical-path removal prompt stays on](#why-the-critical-path-removal-prompt-stays-on)
* **`has no effect while the Windows registry cannot be read for managed settings`**: removals keep their usual prompt or denial, and the variable takes effect with no restart if a later read of the registry succeeds. If removals keep getting a prompt or denial, see [Why the critical-path removal prompt stays on](#why-the-critical-path-removal-prompt-stays-on)

A missing line doesn't mean the prompt is on: an Agent SDK app with no `stderr` option sees no line, and removals can still run with no prompt. Otherwise, check that you set the variable in the launch environment, that the session [can enter `bypassPermissions` mode](#skip-all-checks-with-bypasspermissions-mode), and that `claude` isn't inside another session. Some sessions [start without the variable](#why-the-critical-path-removal-prompt-stays-on).

If you see one of these lines and didn't set the variable, find where it's set, such as your shell profile, and remove it.

#### Why the critical-path removal prompt stays on

If `CLAUDE_CODE_EVEN_MORE_DANGEROUSLY_SKIP_PERMISSIONS` has no effect and removals keep their [usual prompt or denial](#critical-path-removals-in-each-permission-mode), check for causes such as these:

* **Something else handles permission prompts**: a [`--permission-prompt-tool`](/docs/en/cli-reference#cli-flags) or an Agent SDK [`canUseTool` callback](/docs/en/agent-sdk/user-input) without [`--permission-prompts none`](/docs/en/headless#turn-off-permission-prompts-in-unattended-runs), a [`PermissionRequest` hook](/docs/en/hooks#permissionrequest) with any matcher, or a [mod](/docs/en/plugins/mods/events#hook-the-settings-hook-events) that handles that event. Remove the hook, mod, tool, or callback and restart `claude`
* **The [VS Code extension](/docs/en/vs-code)'s chat panel or the [Desktop app](/docs/en/desktop) runs the session**: start `claude` in a terminal instead, such as an IDE's integrated terminal
* **A rule covers Bash, Edit, or Read**: a [deny or ask rule](/docs/en/permissions#manage-permissions) that targets one of these tools, at launch or once Claude Code reads it during the session, even if you remove it later. Remove the rule and restart `claude`. To leave a tool out, use [`--tools`](/docs/en/cli-reference#cli-flags) instead of a deny rule
* **[`permissions.blockReadsOutsideWorkingDirectories`](/docs/en/settings-reference#permissions-blockreadsoutsideworkingdirectories) is on**: remove the setting from every settings file that sets it to `true`, then restart `claude`
* **`claude` runs inside another session**: a `claude` started from a session's Bash tool or a hook, even with the variable on its command line. Start `claude` from your own shell. Don't rely on this nested-session limit as a security boundary
* **A `PreToolUse` hook answers `ask` for a removal**: change what the hook returns
* **Claude Code starts the session for you**: [background sessions](/docs/en/agent-view), [agent team](/docs/en/agent-teams) teammates in split panes, and sessions a [Remote Control](/docs/en/remote-control) server creates start without the variable. Start `claude` from your own shell
* **Managed settings can't be read**: Claude Code hasn't successfully read your [managed settings](/docs/en/managed-settings) sources. If server-managed settings keep failing to load, see [Remote managed settings failed to load](/docs/en/errors#remote-managed-settings-failed-to-load). For any other failure that isn't a registry query, ask whoever manages that source to fix it
* **The Windows registry can't be queried**: on Windows and in WSL, the variable needs an answer from the registry, even when [WSL doesn't use it for settings](/docs/en/settings-reference#wslinheritswindowssettings). The query can fail for the whole session in a container on a WSL2 kernel, or in WSL when Windows isn't in English or interop is off. If interop is off, turn it on. Otherwise, run those removals yourself

### Remove-Item in PowerShell

When you enable the [PowerShell tool](/docs/en/tools-reference#powershell-tool), Claude Code gives `Remove-Item` and the `cmd` built-ins `rd`, `rmdir`, `del`, and `erase` their own checks, separate from the `rm` critical-path list. For `Remove-Item`, the outcome depends on the target, and the first matching case applies:

* **System paths**: the filesystem root and its top-level directories, drive roots and their top-level directories, and your home directory. Claude Code denies the command in every mode, without asking you.
* **Wildcards**: a bare `*`, or any target ending in `/*` or `\*`, including a glob under a shell variable such as `$dir/*`. Claude Code denies the command in every mode, without asking you, before the [classifier](#eliminate-prompts-with-auto-mode) sees it.
* **Your working directory or one of its parents, with `-Recurse`**: Claude Code treats the command like any other that needs approval in your permission mode, so it asks you in modes that ask, sends it to the classifier in `auto` mode, and denies it in `dontAsk` mode. `bypassPermissions` mode skips this check.

The system-paths case also applies to `rd`, `rmdir`, `del`, and `erase` when Claude runs them through `cmd`, as in `cmd /c rd /s /q C:\Users`. By default, Claude Code denies such a command in every mode, without asking you. This `cmd` check requires Claude Code v2.1.283 or later.

When judging a `cmd` target, Claude Code treats a PowerShell variable that follows literal text as empty. That makes `cmd /c rd /s /q "C:\$name"` a removal of `C:\`, so it is denied too. A trailing wildcard counts as the folder it empties, so `cmd /c del /q C:\*` is denied and `cmd /c del /q dist\*` in your project is not.

To turn the `cmd` check off, set [`CLAUDE_CODE_DISABLE_POWERSHELL_CMD_RM_DENY=1`](/docs/en/env-vars#variables) in the environment that launches Claude Code. Claude Code ignores this variable in a settings file's `env` block. `Remove-Item` on a system path stays denied either way.

## See also

* [Permissions](/docs/en/permissions): allow, ask, and deny rules; managed policies
* [Configure auto mode](/docs/en/auto-mode-config): tell the classifier which infrastructure your organization trusts
* [Hooks](/docs/en/hooks): custom permission logic via `PreToolUse` and `PermissionRequest` hooks
* [Security](/docs/en/security): safeguards and best practices
* [Sandboxing](/docs/en/sandboxing): filesystem and network isolation for Bash commands
* [Non-interactive mode](/docs/en/headless): run Claude Code with the `-p` flag