# Configure permissions
Source: https://code.claude.com/docs/en/permissions

Control what Claude Code can access and do with fine-grained permission rules, modes, and managed policies.

Use permission rules to pre-approve, deny, or require approval for specific Claude Code actions. An action that no rule matches can still run, depending on settings such as your [permission mode](#permission-modes).

## Permission system

Claude Code uses a tiered permission system to balance power and safety. The table shows, for each tool type, whether Manual mode asks before the action runs. The other [permission modes](#permission-modes) change which of these ask you; in auto mode a classifier reviews actions instead of you, and [how the classifier evaluates actions](/docs/en/permission-modes#how-the-classifier-evaluates-actions) lists which ones it sees.

| Tool type | Example | Approval required | "Yes, and don't ask again" behavior |
| :- | :- | :- | :- |
| Read-only | File reads, Grep | No, within the [working directory and additional directories](#working-directories) | N/A |
| Bash commands | Shell execution | Yes, except a built-in set of [read-only commands](#read-only-commands) | Permanently per repository and command |
| File modification | Edit/write files | Yes, except files such as Claude Code's own plan and [auto memory](/docs/en/memory#auto-memory) files | Until session end |
| Web fetch | WebFetch | Yes, except a built-in set of [preapproved documentation domains](/docs/en/tools-reference#webfetch-tool-behavior) | Permanently per repository and domain |
| Web search | WebSearch | Yes | Permanently per repository |

A permission prompt shows what Claude is about to do, followed by your options. This example is the prompt for a Bash command, from a session in Manual mode:

![A Claude Code permission prompt titled Bash command. It shows the description 'Run the test suite' and the command npm test, then asks 'Do you want to proceed?' with four options: Yes; Yes, and don't ask again for: npm test \*; Yes, and switch to auto mode; and No. The footer shows the keys to amend and cancel.](https://mintcdn.com/claude-code/DEDiQLmRznKLGtmF/images/permission-prompt-bash-light.png?fit=max\&auto=format\&n=DEDiQLmRznKLGtmF\&q=85\&s=794c20c00a532a1b95e9d82cf066cf12)

The third option, **Yes, and switch to auto mode**, [doesn't appear on every prompt](/docs/en/permission-modes#switch-permission-modes).

When you choose "Yes, and don't ask again" and the approval saves permanently, such as for a Bash command or a WebFetch domain, Claude Code saves the rule to `.claude/settings.local.json` at the root of the git repository, resolved through [worktrees](/docs/en/worktrees) to the main checkout. The rule applies to future sessions anywhere in that repository, including sessions started in subdirectories and in worktrees. A file-modification approval isn't saved to the file: as the table shows, it lasts until the session ends. In some cases, such as outside a git repository or on Windows, Claude Code doesn't use the repository root; [Where Claude Code looks for each file](/docs/en/settings#where-claude-code-looks-for-each-file) lists those cases and where it saves the rule instead.

> [!TIP]
>
> Some permission prompts offer only a one-time approval. To stop the prompts for commands such as `watch` or `find -delete`, see [which rules can approve them](#exec-wrappers-and-find-actions).

### Add a comment when you answer a permission prompt

You can attach a note to Claude when you approve or deny a single action. On most permission prompts, including Bash, PowerShell, file, and MCP tool prompts, move to **Yes** or **No** and press `Tab` to open a comment field on that option. WebFetch and browser prompts don't offer the field. The options that allow the action for the rest of the session or save a rule don't take one either.

With the field open, type the comment and then press one of these keys:

* `Enter`: submits your answer with the comment attached. If you leave the field empty, Claude Code submits the answer without a comment.
* `Tab`: closes the field without answering. To send the text you typed, press `Tab` again before you answer.
* `Shift+Tab`: on a file prompt, such as an Edit or Write prompt, closes the field the same as `Tab`. Before v2.1.235, pressing `Shift+Tab` inside the field instead selected the option that allows the action for the rest of the session, so Claude Code approved the action for the rest of the session and discarded the comment.

Claude Code delivers the comment differently depending on how you answered:

* **Yes**: Claude Code runs the action, then sends your comment to Claude after the result.
* **No**: Claude Code sends your comment to Claude as the reason for the denial, and Claude continues working. If you select **No** without a comment on a prompt from the main conversation, Claude Code stops the turn.

## Manage permissions

You can view and manage Claude Code's tool permissions with `/permissions`. The dialog lists all permission rules and the `settings.json` file each rule comes from. You can open the dialog while Claude is working: when you add or remove a rule, Claude Code applies the change starting with Claude's next tool call in the same turn. Before v2.1.234, Claude Code queued the command until the turn finished.

* **Allow** rules let Claude Code use the specified tool without manual approval.
* **Ask** rules prompt for confirmation when Claude tries to use the specified tool.
* **Deny** rules prevent Claude Code from using the specified tool.

Rules are evaluated in order: deny, then ask, then allow. The first match in that order determines the outcome, and rule specificity doesn't change the order.

A broad deny rule like `Bash(aws *)` blocks every matching call, including calls that also match a narrower allow rule like `Bash(aws s3 ls)`. An allow rule can't carve an exception out of a deny rule. The same precedence applies between ask and allow: a matching ask rule prompts even when a more specific allow rule also matches the same call.

Deny rules behave differently depending on whether they name a tool or scope a pattern within one. A bare tool name like `Bash` removes the tool from Claude's context entirely, so Claude never sees it. If you add such a rule mid-session, Claude can't call the tool from its next tool call on; [Denying an entire tool](/docs/en/prompt-caching#denying-an-entire-tool) covers what happens to a definition Claude has already seen. A scoped rule like `Bash(rm *)` leaves the tool available and blocks matching calls when Claude attempts them.

Bare-name removal applies to every tool except [`EndConversation`](/docs/en/tools-reference#endconversation-tool-behavior): a deny rule can't remove it while any other tool remains, and an ask rule never prompts for it.

> [!NOTE]
>
> Permission rules are enforced by Claude Code, not by the model. Instructions in your prompt or `CLAUDE.md` shape what Claude tries to do, but they don't change these rules. To grant or revoke access, use `/permissions`, the rules described here, a [permission mode](/docs/en/permission-modes), or a [PreToolUse hook](#extend-permissions-with-hooks).

When [auto mode](/docs/en/permission-modes#eliminate-prompts-with-auto-mode) is available to your session, the dialog also includes the [auto mode classifier rules](/docs/en/auto-mode-config#edit-rules-from-permissions). Select the **Auto mode** tab to view them.

## Permission modes

Claude Code supports several permission modes that control how it approves tool calls. See [Permission modes](/docs/en/permission-modes) for when to use each one. To change the default permission mode for new sessions, set `defaultMode` in your [settings files](/docs/en/settings#where-settings-live). [Which mode a session starts in](/docs/en/permission-modes#which-mode-a-session-starts-in) covers the built-in default for each plan and what the VS Code extension reads.

| Mode | Description |
| :- | :- |
| `default` | Prompts before most edits, shell commands, and network requests. Labeled Manual in the CLI, the VS Code and JetBrains extensions, and the desktop app, and Claude Code accepts `manual` as an alias |
| `acceptEdits` | Automatically accepts file edits and common filesystem commands such as `mkdir`, `touch`, `mv`, and `cp` for paths in the working directory or `additionalDirectories` |
| `plan` | Claude reads files and runs shell commands to explore, [as your session allows](/docs/en/permission-modes#analyze-before-you-edit-with-plan-mode). Labeled Plan in the CLI and the VS Code extension |
| `auto` | Runs without routine prompts; before actions such as shell commands and network requests run, a background [classifier](/docs/en/permission-modes#eliminate-prompts-with-auto-mode) checks that they align with your request |
| `dontAsk` | Auto-denies every call that would otherwise prompt, though in [some setups](#precedence-among-rules-hooks-and-mods) a [mod](/docs/en/plugins/mods/overview) you installed can still approve some of those calls. File reads in your working directories and other actions that need no approval still run, as do tools pre-approved via `/permissions` or `permissions.allow` rules. `AskUserQuestion` and [some other calls](/docs/en/permission-modes#allow-only-pre-approved-tools-with-dontask-mode) are denied even if you've allowed them |
| `bypassPermissions` | Skips permission prompts, except for the [actions no mode auto-approves](/docs/en/permission-modes#actions-no-mode-auto-approves) |

> [!WARNING]
>
> In `bypassPermissions` mode, Claude Code skips permission prompts, including for writes to [protected paths](/docs/en/permission-modes#protected-paths) such as `.git` and `.claude`. The [cross-session messaging safeguards](/docs/en/permission-modes#skip-all-checks-with-bypasspermissions-mode) still apply. Only use this mode in isolated environments like containers or VMs where Claude Code can't cause damage.

To prevent `bypassPermissions` or `auto` mode from being used, set [`permissions.disableBypassPermissionsMode`](/docs/en/settings-reference#permissions-disablebypasspermissionsmode) or [`permissions.disableAutoMode`](/docs/en/settings-reference#disableautomode) to `"disable"`. These are most useful in [managed settings](#managed-settings) where they can't be overridden.

To deny calls that would wait on a permission prompt, so an unattended session keeps working, set [`permissions.denyInsteadOfPrompting`](/docs/en/settings-reference#permissions-denyinsteadofprompting) to `true` in your user or managed settings. `dontAsk` is a permission mode of its own, while this key works with the permission mode you're in.

## Permission rule syntax

Permission rules follow the format `Tool` or `Tool(specifier)`.

### Match all uses of a tool

To match all uses of a tool, use only the tool name without parentheses:

| Rule | Effect |
| :- | :- |
| `Bash` | Matches all Bash commands |
| `WebFetch` | Matches all web fetch requests |
| `Read` | Matches all `Read` tool calls |

`Bash(*)` is equivalent to `Bash` and matches all Bash commands. As a deny rule, both forms remove the tool from Claude's context.

The label shown for a tool in the transcript and permission dialog can differ from its canonical name. For example, the tool labeled `Stop Task` in the transcript has the canonical name `TaskStop`. Permission rules and [hook matchers](/docs/en/hooks) don't match the label, so a rule written as `Stop Task` doesn't match. For deny and ask rules, a [startup warning](/docs/en/errors#matches-no-tool) says so. Use the canonical names listed in the [tools reference](/docs/en/tools-reference).

#### Allow a file tool outside the working directories

With an `Edit(*)`, `Write(*)`, or `NotebookEdit(*)` allow rule, you pre-approve the tool only in the [working directories](#working-directories). To pre-approve paths outside them too, write the bare name of each tool you want, such as `Edit` or `Read`. Some calls still aren't pre-approved, such as writes to [protected paths](/docs/en/permission-modes#protected-paths) and reads from [network paths](#network-paths).

When the startup warning says your `Read(*)` rule `adds nothing to Read's default`, you can delete the rule from your settings file.

> [!WARNING]
>
> Don't rely on a file-tool `(*)` allow rule to keep the tool in the working directories. Versions before v2.1.317 treat the rule as the bare name, and later versions can too if Anthropic turns the working-directory limit off. Instead, [block file-tool reads and writes outside the working directories](#block-file-tool-reads-and-writes-outside-the-working-directories).

### Use specifiers for fine-grained control

Add a specifier in parentheses to match specific tool uses:

| Rule | Effect |
| :- | :- |
| `Bash(npm run build)` | Matches the exact command `npm run build` |
| `Read(./.env)` | Matches reading the `.env` file in the current directory |
| `WebFetch(domain:example.com)` | Matches fetch requests to example.com |

### Match by input parameter

To block a tool call, or see a permission prompt for it, based on one of its input parameters, write a deny or ask rule as `Tool(param:value)`. For a tool from an MCP server, also see [Match a parameter on an MCP tool](#match-a-parameter-on-an-mcp-tool).

These example rules each match one scalar parameter:

| Rule | Matches |
| :- | :- |
| `Agent(model:opus)` | Agent calls that request the Opus model tier |
| `Agent(isolation:worktree)` | Agent calls that request a git worktree |
| `Bash(run_in_background:true)` | Bash calls that run in the background |

On a built-in tool, you can match a parameter only when its value is a string, number, or Boolean. An allow rule for one parameter value wouldn't establish that the call is safe overall, so allow rules continue to use each tool's specifier syntax.

Parameter matching follows these rules:

* The parameter name must be a direct field of the tool's input, such as `model` on the Agent tool. You can't name a field nested inside an object or array
* Each rule names one parameter. To gate on both `model` and `isolation`, write two rules, `Agent(model:opus)` and `Agent(isolation:worktree)`, rather than combining them in one rule
* On most tools, the value supports `*` as a wildcard that matches any sequence of characters, so `Agent(isolation:*)` matches any explicit isolation value. Without `*`, your rule must match the parameter's whole value
* A parameter the model omits is never matched, so `Agent(model:*)` doesn't match a call that leaves `model` unset
* The value is compared against the literal input Claude sends, before any normalization. `Agent(model:opus)` matches the alias `opus` but not a full model ID
* A `Skill(skill:<name>)` deny rule instead [matches the skill under any of its names](/docs/en/skills#restrict-claude’s-skill-access), such as its alias or display name
* Whitespace around the colon is ignored

You can't match a tool's primary content field this way: `command` for Bash and PowerShell, `file_path` for Read, Edit, and Write, `path` for Grep and Glob, `notebook_path` for NotebookEdit, and `url` for WebFetch. A rule like `Bash(command:rm *)` would be bypassable by a compound command, so Claude Code ignores it and emits a startup warning. Use `Bash(rm *)`, `Read(./path)`, or `WebFetch(domain:host)` instead.

#### Match a parameter on an MCP tool

To block calls to an MCP tool based on a parameter's value, add a deny rule in the form `mcp__<server>__<tool>(param:value)` to a settings file. Parameter rules for MCP tools in settings files require Claude Code v2.1.352 or later.

For example, on a server you named `github`, these settings block calls to the `create_pull_request` tool when its `repo` parameter starts with `acme-private`:

```json theme={null}
{
  "permissions": {
    "deny": ["mcp__github__create_pull_request(repo:acme-private*)"]
  }
}
```

To find the tool name, parameter names, and values to use in your rule, [check the parameters that Claude sends](#check-the-parameters-claude-sends).

A deny or ask rule for an MCP tool's parameter also matches a call in these cases:

* **Different letter case**: Claude Code ignores letter case in the parameter's name and value
* **A list**: if Claude sets the parameter to a list of strings, numbers, or Booleans, your rule applies when any element matches
* **An object**: if Claude sets the parameter to an object, or to a list containing an object, your rule applies without checking the value you wrote

A parameter rule for an MCP tool must name one tool and a parameter. When Claude Code loads a settings file, it skips rules such as `mcp__github(repo:x)` for a whole server, `mcp__github__*(repo:x)` for a tool pattern, and an MCP allow rule with parentheses. Claude Code lists the skipped rule in the invalid-settings dialog when an interactive session starts, and in [`claude doctor`](/docs/en/debug-your-config#check-resolved-settings) output.

#### Check the parameters Claude sends

To see the parameter names and values Claude sends to a tool, run `claude -p` in your shell with [`stream-json` output](/docs/en/headless#stream-responses) and a prompt that calls for that tool. This example asks for a subagent on Opus, which Claude starts with the Agent tool:

```bash theme={null}
claude -p "Use a subagent on Opus to list the test files" --output-format stream-json --verbose
```

In the output, find the `tool_use` block whose `name` is the tool you're checking, `Agent` in this example. Its `input` holds the names and values.

### Wildcard patterns

A `*` in a Bash rule matches any text, including spaces, so one rule covers a family of commands. A rule with no `*` matches one exact command.

> [!WARNING]
>
> Put the `*` after the subcommand. In `git log --oneline main`, `git` is the program and `log` is the subcommand, the word that determines what the program does. Claude Code matches everything before the first `*` as written, so those words are what limit the rule: `Bash(git log *)` allows only `git log` commands, and `Bash(git *)` allows every git command. Claude Code [warns at startup](/docs/en/errors#has-a-wildcard-before-the-rest-of-the-command) about an allow rule with a `*` before the subcommand, such as `Bash(git * main)`.

Write the command you want Claude to run without asking, and replace the parts that vary with `*`. With this configuration, Claude Code runs npm scripts and git commits without asking and refuses commands that begin with `git push`. A push written another way, such as `git -C . push`, isn't matched; see [what a Bash rule doesn't match](#bash-rule-limits).

```json theme={null}
{
  "permissions": {
    "allow": [
      "Bash(npm run *)",
      "Bash(git commit *)"
    ],
    "deny": [
      "Bash(git push *)"
    ]
  }
}
```

A `*` can go anywhere in the rule: at the start, in the middle, or at the end. Each row shows a rule, commands it matches, and nearby commands it doesn't match:

| You write | Matches | Doesn't match |
| :- | :- | :- |
| `Bash(npm run build)` | `npm run build` | `npm run build --watch` |
| `Bash(npm run *)` | `npm run build`, `npm run test --watch`, `npm run` | `npm install` |
| `Bash(git log * main)` | `git log --oneline main`, `git log -5 main`, `git log --output=<file> main` | `git log main`, `git push origin main` |
| `Bash(git * main)` | `git merge main`, `git push origin main`, `git -c core.fsmonitor=<script> diff main` | `git log` |
| `Bash(* --version)` | `node --version`, `bash -c 'echo hi' --version` | `node -v` |
| `Bash(ls *)` | `ls -la`, `ls` | `lsof` |
| `Bash(ls*)` | `ls -la`, `lsof` | |
| `Bash(* --help *)` | `npm --help x` | `npm --help` |

Three matching rules produce those rows:

* **The `*` stands in for whatever text is in its place.** In `Bash(git * main)`, it stands in for the subcommand, so Claude Code matches every git subcommand and every option before it. That includes `-c`, which makes git run a program you name. In `Bash(* --version)`, the `*` stands in for the program, so any program matches.
* **A `*` at the end, with a space before it, also matches the bare command.** `Bash(ls *)` matches `ls`, and `Bash(git log *)` matches `git log`. That holds only when the trailing `*` is the rule's only wildcard: `Bash(* --help *)` matches `npm --help x` but not `npm --help`.
* **The space before a trailing `*` is part of the rule.** `Bash(ls *)` requires a space after `ls`, so `lsof` doesn't match. `Bash(ls*)` has no space, so it matches `lsof` too.

The `:*` suffix is an equivalent way to write a trailing wildcard, so `Bash(ls:*)` matches the same commands as `Bash(ls *)`.

The permission dialog writes the space-separated form when you select "Yes, and don't ask again" for a command prefix. The `:*` form is only recognized at the end of a pattern. In a pattern like `Bash(git:* push)`, the colon is treated as a literal character and won't match git commands.

### Tool name wildcards

Deny and ask rules also accept glob patterns in the tool-name position. The pattern must match the full tool name: `"*"` matches every tool, and `"mcp__*"` matches every MCP tool across all servers. A tool matched by a bare-name glob deny rule is removed from Claude's context, the same as a bare tool name, including the [`EndConversation`](/docs/en/tools-reference#endconversation-tool-behavior) exception: a glob deny can't remove it while any other tool remains, and a glob ask never prompts for it. This configuration denies every MCP tool:

```json theme={null}
{
  "permissions": {
    "deny": [
      "mcp__*"
    ]
  }
}
```

Allow rules accept tool-name globs only after a literal `mcp__<server>__` prefix. The server segment must be glob-free so the rule names a specific server you configured. `mcp__puppeteer__*` matches every tool from the `puppeteer` server, and `mcp__github__get_*` matches its `get_` tools. An unanchored allow glob such as `"*"`, `"B*"`, or `"mcp__*"` is skipped and doesn't auto-approve anything.

A deny or ask rule whose tool name matches no known tool produces a [startup warning](/docs/en/errors#matches-no-tool) to catch typos. Tool names containing `_` or `*` are exempt from the check, and so are the names of tools Claude Code has removed, such as `TaskOutput`.

## Tool-specific permission rules

### Bash

[Wildcard patterns](#wildcard-patterns) shows which commands each Bash rule shape matches and where to put the `*`.

#### Compound commands

> [!TIP]
>
> Claude Code is aware of shell operators, so a rule like `Bash(safe-cmd *)` won't give it permission to run the command `safe-cmd && other-cmd`. The recognized command separators are `&&`, `||`, `;`, `|`, `|&`, `&`, and newlines. Every subcommand must be allowed for a compound command to run without a prompt, for example because the subcommand matches an allow rule or is a [read-only command](#read-only-commands).

Deny and ask rules apply when any subcommand matches them, including a command nested inside a subshell, a command substitution, or a control-flow body such as a `for` loop. An ask rule like `Bash(git clean *)` still prompts you for `cd /tmp && git clean -f` or `echo "$(git clean -f)"`, even in [auto mode](/docs/en/permission-modes#eliminate-prompts-with-auto-mode).

When `&&` or `||` has nothing after it, such as in `npm test &&`, Claude Code treats the command as unparseable and doesn't split it into subcommands for allow-rule matching, so a rule such as `Bash(npm *)` doesn't approve it.

When you approve a compound command with "Yes, and don't ask again", Claude Code saves a separate rule for each subcommand that requires approval, rather than a single rule for the full compound string. For example, approving `git status && npm test` saves a rule for `npm test`, so future `npm test` invocations are recognized regardless of what precedes the `&&`. Subcommands like `cd` into a directory outside your working directories generate their own Read rule for that path. Up to 5 rules may be saved for a single compound command.

#### Wrappers

Before matching Bash rules, Claude Code strips a fixed set of wrappers, so a rule like `Bash(npm test *)` also matches `timeout 30 npm test`. The stripped wrappers are `timeout`, `time`, `nice`, `nohup`, and `stdbuf`, plus the shell builtins `command` and `builtin`, and zsh's `noglob`. Each runs its argument as the actual command. Two related forms aren't stripped: the query form `command -v`, which looks up a command rather than running one, and zsh's `nocorrect`.

Claude Code also strips these prefixes:

* **Environment variable assignments**: an allow rule matches past only certain known-safe variables, so `Bash(npm test *)` matches `NODE_ENV=test npm test`. A deny or ask rule matches past any leading assignment, so `Bash(rm *)` in deny still matches `FOO=bar rm -rf tmp/`.
* **`xargs` with no flags**: an allow rule such as `Bash(grep *)` matches `xargs grep pattern`, but not `xargs -n1 grep pattern`.

Claude Code doesn't strip development environment runners such as `direnv exec`, `devbox run`, `mise exec`, `npx`, and `docker exec`. Because these tools execute their arguments as a command, a rule like `Bash(devbox run *)` matches whatever comes after `run`, including `devbox run rm -rf .`.

To approve work inside an environment runner, write a specific rule that includes both the runner and the inner command, such as `Bash(devbox run npm test)`.

#### Exec wrappers and `find` actions

A prefix rule like `Bash(watch *)` or `Bash(find *)` can't auto-approve the following commands, so in Manual mode they prompt:

* **Exec wrappers**: such as `watch`, `setsid`, `ionice`, and `flock`
* **`find`**: with an action that runs commands, deletes files, or writes files, such as `-exec`, `-delete`, `-rm`, or `-fprint`, or with `-files0-from`, which takes the paths to search from a file

To approve a specific invocation that has no `*` in it, write an exact-match rule for the full command string, such as `Bash(find build -type f -delete)`.

When the command has a `*`, as in `find . -name '*.tmp' -delete`, Claude Code reads the rule as a [wildcard pattern](#wildcard-patterns), not an exact match, so the command still prompts. Approve it each time it prompts, or use a [PreToolUse hook](/docs/en/hooks#pretooluse-decision-control) that returns `"allow"` for it.

#### What a Bash rule doesn't match

A Bash rule matches the command text Claude writes, after Claude Code splits [compound commands](#compound-commands) and strips [wrappers](#process-wrappers). It doesn't match the same program invoked in a different form, so a deny or ask rule covers the invocation Claude usually produces and isn't a security boundary around the program. These rules in `deny` or `ask` stop the first form and not the others:

| Rule | Stops | Doesn't stop |
| :- | :- | :- |
| `Bash(curl *)` | `curl https://example.com` | `/usr/bin/curl https://example.com`, `sh -c 'curl https://example.com'` |
| `Bash(rm *)` | `rm -rf build/` | `/bin/rm -rf build/`, `bash -c 'rm -rf build/'` |
| `Bash(git push *)` | `git push origin main` | `git -C . push origin main`, `git -c push.default=current push origin main` |

Your other rules and the permission mode decide the commands in the last column. Like Bash rules, [PowerShell rules](#powershell) aren't a security boundary.

For filesystem and network enforcement that doesn't depend on the command text, use [sandboxing](/docs/en/sandboxing). To inspect the full command text with your own logic before it runs, use a [PreToolUse hook](#extend-permissions-with-hooks).

#### Read-only commands

A built-in set of read-only Bash commands can run without a prompt on paths in your [working directories](#working-directories). The set includes `ls`, `cat`, `echo`, `pwd`, `head`, `tail`, `grep`, `find`, `wc`, `which`, `diff`, `stat`, `du`, `cd`, and read-only forms of `git`.

To require a prompt for one of these commands, add an `ask` rule. In auto mode, these commands can also wait for the [classifier's review](/docs/en/permission-modes#how-the-classifier-evaluates-actions).

A redirect such as `ls > out.txt` adds a check on the target. See [Redirections](#redirections).

In Manual mode, commands from this set still prompt in cases such as these:

* **Paths outside your working directories**: most of these commands prompt.
* **Unquoted globs for commands with write-capable flags**: commands with write-capable or exec-capable flags, such as `find`, `sort`, `sed`, and `git`, prompt when an unquoted glob is present, because the glob could expand to a flag like `-delete`. Commands such as `ls *.ts` and `head src/*.py` run without a prompt despite the unquoted glob.
* **`docker` pointed at another daemon**: read-only forms of `docker` prompt when the command carries a flag that selects a different daemon, such as `-H`, `--context`, or Podman's `--url` and `--connection`.
* **`file` with path-opening flags**: `file` prompts when it passes `-m`/`--magic-file` or `-f`/`--files-from`, because those flags make `file` open the paths named in the flag's value.
* **`git` in another repository**: after an earlier `cd` into that repository, forms such as `git status` can prompt. This prompt requires Claude Code v2.1.325 or later. Adding the repository to [`permissions.additionalDirectories`](#working-directories) doesn't stop this prompt.
* **`ps` that could print environment variables**: `ps` prompts when one of its arguments could act as the `e` option, such as in `ps auxe` or `ps aux -e`, because that option prints process environment variables. `ps aux` and `ps -ef` run without a prompt. The check on dashed forms such as `ps aux -e` requires Claude Code v2.1.290 or later.
* **`which` with flags beyond lookup and display**: `which` prompts when it passes a flag such as `-i`/`--read-alias` or `--read-functions`. `which node` and `which -a node` run without a prompt.
* **Network paths on Windows**: a command whose arguments include a network (UNC) path, such as `\\server\share\file`, prompts because accessing a network path can send your Windows credentials to the host it names. The same check applies to [PowerShell tool](/docs/en/tools-reference#powershell-tool) commands.
* **Writes to special shell variables**: a command that sets, unsets, or loops over certain special shell variables, such as `PATH` or `IFS`, prompts even when the rest of the command is read-only.
* **Commands the analysis can't parse**: when Claude Code can't fully parse a command, it asks for approval instead of treating the command as read-only. Commands longer than 10,000 characters always prompt because they exceed what the analysis parses.

A `cd` into a literal path such as `packages/api` is also read-only when the path is inside your working directory or an [additional directory](#working-directories). A compound command like `cd packages/api && ls` runs without a permission prompt when each part qualifies on its own.

A `cd` combined with another command can still need your approval, for example:

* **`cd` with `git`**: prompts when the `cd` changes into a different directory, since running `git` in a new directory can execute that directory's hooks.
* **`cd` with a redirect**: prompts when Claude Code can't determine which directory the redirect target resolves against after the `cd` runs. A command whose only redirect target is `/dev/null`, such as `cd app; grep -r pattern . 2>/dev/null`, doesn't prompt, because `/dev/null` doesn't depend on the working directory.

> [!WARNING]
>
> Bash permission patterns that try to constrain command arguments are fragile. If you allow `Bash(curl http://github.com/*)`, the rule doesn't pre-approve some GitHub requests, for example:
>
> * Options before URL: `curl -X GET http://github.com/...`
> * Different protocol: `curl https://github.com/...`
> * Redirects: `curl -L http://short.example.com/xyz`, which redirects to GitHub
> * Variables: `URL=http://github.com && curl $URL`
>
> For more reliable URL filtering, consider:
>
> * **Restrict Bash network tools**: use deny rules to stop `curl`, `wget`, and similar commands, then use the WebFetch tool with `WebFetch(domain:github.com)` permission for allowed domains. A deny rule doesn't match the same program by path or inside `sh -c`, so pair it with the [sandbox network allowlist](/docs/en/sandbox-setup#network-isolation); see [what a Bash rule doesn't match](#bash-rule-limits)
> * **Use PreToolUse hooks**: implement a hook that validates URLs in Bash commands and blocks disallowed domains
> * **Add CLAUDE.md guidance**: describe your allowed curl patterns in `CLAUDE.md`. This shapes what Claude tries but doesn't enforce a boundary, so pair it with one of the options above
>
> Note that using WebFetch alone doesn't prevent network access. If Bash is allowed, Claude can still use `curl`, `wget`, or other tools to reach any URL.

#### Redirections

In the [regular permission flow](#how-permissions-interact-with-sandboxing), when a command that Claude Code [can analyze](#read-only-commands) redirects output or input, Claude Code checks the redirect target:

* **Output redirects**: for `> file`, `>> file`, or `2> file`, the check covers your `Edit` allow and deny rules, [protected paths](/docs/en/permission-modes#protected-paths), and the [working directories](#working-directories). A rule such as `Bash(git commit *)` allows the command, not the target. A target that starts with `~` or contains a glob character needs your approval.
* **Input redirects**: for `< file`, the check covers your `Read` allow and deny rules and the working directories. A target outside the working directories needs your approval unless an allow rule covers it. A target that contains a glob pattern, or a relative path that follows a `cd` in the same command, needs your approval even when an allow rule covers it. Claude Code checks input targets in v2.1.257 and later.

Targets with no file behind them aren't checked: `/dev/null`, file-descriptor forms such as `2>&1` and `<&3`, and here-docs and here-strings.

In the regular permission flow, Claude Code also checks the files a `tee` command writes, including in a pipeline such as `make | tee build.log`. The check covers your `Edit` allow and deny rules, [protected paths](/docs/en/permission-modes#protected-paths), and the [working directories](#working-directories). An allow rule such as `Bash(tee *)` doesn't cover a destination outside the working directories. Claude Code checks `tee` targets in v2.1.269 and later.

### PowerShell

PowerShell permission rules use the same shape as [Bash rules](#wildcard-patterns), and a bare `PowerShell` or `PowerShell(*)` matches every command. This configuration allows `Get-ChildItem` and `git commit` commands while blocking `Remove-Item`:

```json theme={null}
{
  "permissions": {
    "allow": [
      "PowerShell(Get-ChildItem *)",
      "PowerShell(git commit *)"
    ],
    "deny": [
      "PowerShell(Remove-Item *)"
    ]
  }
}
```

Common aliases are canonicalized before matching. A rule written for the cmdlet name also matches those aliases, so `PowerShell(Get-ChildItem *)` matches `gci`, `ls`, and `dir` as well. Matching is case-insensitive.

Claude Code parses the PowerShell AST and checks each command in a compound command independently. Pipeline operators `|`, statement separators `;`, and on PowerShell 7+ the chain operators `&&` and `||` split a compound command into subcommands. Every subcommand must be allowed for the compound command to run without a prompt, for example by matching an allow rule.

### Read and Edit

To block Claude's file tools from reading a file or directory, add a `Read` deny rule for its path, such as `Read(./.env)` or `Read(./secrets/**)`; [Exclude sensitive files](/docs/en/settings-reference#exclude-sensitive-files) has a paste-ready example. If your project has a `.claudeignore` file, it has no effect, so move its entries into `Read` deny rules.

#### What `Read` and `Edit` rules cover

`Edit` rules apply to all built-in tools that edit files. Claude makes a best-effort attempt to apply `Read(path)` deny rules to all built-in tools that read files like Grep and Glob. It makes the same attempt to apply `Read(path)` deny rules to `@file` mentions in your prompts and to the selection and open-file context that a connected [IDE](/docs/en/vs-code-settings#the-built-in-ide-mcp-server) shares with Claude.

A `Read(path)` deny rule also applies to image paths you paste in the terminal and directories you @-mention:

* **Image path**: when you paste an image's path or drag an image file into your prompt in the terminal and the rule matches that path, Claude Code doesn't attach the image. If the paste holds no other image, the path stays in your prompt as text.
* **Directory**: the [listing Claude receives](/docs/en/common-workflows#reference-files-and-directories) leaves out the file and directory names the rule matches.

Claude Code checks pasted image paths and directory listings in v2.1.290 and later.

A `Read` deny rule also blocks the [Edit and Write tools](/docs/en/errors#file-is-covered-by-a-read-deny-rule) on the same path, including creating a new file there. NotebookEdit isn't covered, so add an `Edit` deny rule for paths no tool may change. For the Write tool, the check requires Claude Code v2.1.228 or later.

> [!WARNING]
>
> Read and Edit deny rules apply to Claude's built-in file tools. In a Bash command Claude Code [can analyze](#read-only-commands), they can also apply to [redirection](#redirections) targets and file commands it recognizes, such as `cat`, `head`, `tail`, `sed`, and `tee`.
>
> In Bash, some commands can still read or change a denied file. For example:
>
> * A command that reads files without naming them, such as `grep -r pattern .` run from the directory that holds the file
> * A subprocess that reads or writes files indirectly, like a Python or Node script that opens files itself
>
> To add operating system limits on sandboxed shell commands, [enable the sandbox](/docs/en/sandbox-setup#get-started) and [turn off the unsandboxed retry](/docs/en/sandbox-setup#turn-off-the-retry-with-strict-sandbox-mode).

#### Limit file access through MCP servers

Read and Edit rules don't cover files that an [MCP server](/docs/en/mcp) opens itself. To limit which files Claude can reach through a server, use these controls:

* **Deny MCP file tools**: add a deny rule for each one. For a tool named `read_file`, deny `mcp__*__read_file` to block it on every server. A rule that [names the server](#mcp) stops matching if someone renames the server.
* **Deny resource reads**: a server can also offer files as [resources](/docs/en/mcp#use-mcp-resources). Deny `ReadMcpResourceTool`, which Claude uses to read them and the supporting files of MCP skills.
* **Check the path in each call**: use a [PreToolUse command hook](/docs/en/hooks#match-mcp-tools) to block calls whose path resolves to one you've denied. Set `"onFailure": "block"` so that a [failed hook](/docs/en/hooks#block-the-action-when-a-hook-fails) blocks the call too. A call that reaches the file without naming it, such as a search of a whole folder, still runs.

#### `Write(path)`, `Glob(path)`, and `Grep(path)` rules don't match

Claude Code checks file permissions against `Edit(path)` and `Read(path)` rules. It accepts a rule with a path other than `*` for one of the tools below but doesn't match a read, search, or edit against it. A `Grep(docs/**)` deny rule doesn't stop Grep from searching `docs`. Write the `Edit` or `Read` rule in its place:

* **`Write`, `NotebookEdit`, or legacy `MultiEdit`**: use `Edit(docs/**)` in place of `Write(docs/**)`.
* **`Glob` or `Grep`**: use `Read(docs/**)` in place of `Grep(docs/**)`. As an ask rule, `Read(docs/**)` prompts when Claude calls Grep or Glob on a matching path, but not when a search of a working directory above it returns matching files.

To match every use of one of these tools regardless of path, [write only the tool name](#match-all-uses-of-a-tool).

#### How path patterns match

For Claude's file tools, Read and Edit rules both use [gitignore](https://git-scm.com/docs/gitignore) pattern syntax with four distinct pattern types:

| Pattern | Meaning | Example | Matches |
| - | - | - | - |
| `//path` | Absolute path from filesystem root | `Read(//Users/alice/secrets/**)` | `/Users/alice/secrets/**` |
| `~/path` | Path from home directory | `Read(~/Documents/*.pdf)` | `/Users/alice/Documents/*.pdf` |
| `/path` | Path relative to the settings source | `Edit(/src/**/*.ts)` | `<primary working directory>/src/**/*.ts` in project settings |
| `path` or `./path` | Path relative to current directory | `Read(*.env)` | `<cwd>/*.env` |

> [!WARNING]
>
> A pattern like `/Users/alice/file` isn't an absolute path. The single leading slash anchors at the settings source, not the filesystem root. Use `//Users/alice/file` for absolute paths.

##### Where a pattern anchors

A `/path` pattern anchors at a directory associated with the settings source that defines it, so the same rule matches different locations depending on where you put it:

| Rule defined in | `/path` resolves to |
| :- | :- |
| Project settings at `.claude/settings.json` | `<primary working directory>/path` |
| Local settings at `.claude/settings.local.json` | `<primary working directory>/path` |
| User settings at `~/.claude/settings.json` | `~/.claude/path` |
| A file passed with `--settings <file>` | `<directory of file>/path` |
| CLI flags or session rules | `<primary working directory>/path` |

A rule you add through `/permissions` follows the row for the settings file you save it to.

Local settings rules anchor at the session's [primary working directory](#working-directories), not at the repository root where Claude Code [stores the file](#permission-system). In a session started at the repository root, the two directories are the same; in a [worktree](/docs/en/worktrees) session, a shared rule such as `Edit(/src/**)` matches that worktree's own `src/` directory.

A deny rule such as `Read(/secrets/**)` in user settings blocks `~/.claude/secrets/**`, not a `secrets` directory in your project. To write a rule in user settings that applies inside every project, use a `//` absolute path or a `~/` home-relative path instead.

On Windows, paths are normalized to POSIX form before matching. `C:\Users\alice` becomes `/c/Users/alice`, so use `//c/**/.env` to match `.env` files anywhere on that drive. To match across all drives, use `//**/.env`.

Examples:

* `Edit(/docs/**)`: edits in `<primary working directory>/docs/`, not `/docs/` or `<primary working directory>/.claude/docs/`
* `Read(~/.zshrc)`: reads your home directory's `.zshrc`
* `Edit(//tmp/scratch.txt)`: edits the absolute path `/tmp/scratch.txt`
* `Read(src/**)`: as an allow rule, reads from `<current-directory>/src/` only; as a deny or ask rule, matches a `src` directory at any depth under the current directory

##### How deep a pattern matches

Bare filenames follow gitignore semantics and match at any depth, so `Read(.env)` and `Read(**/.env)` are equivalent:

| Deny rule | Blocks | Does not block |
| - | - | - |
| `Read(.env)` or `Read(**/.env)` | any `.env` at or under a directory that the rule anchors at, such as the current directory. On Claude Code v2.1.325 or later, anchors include each [additional directory](#working-directories) | `.env` anywhere else, such as in another project or above every directory that the rule anchors at |
| `Read(//**/.env)` | any `.env` anywhere on the filesystem | nothing; the rule is anchored at the filesystem root |

A relative pattern with one directory before `/**`, such as `src/**`, matches deeper in a deny or ask rule than in an allow rule:

* **Allow rules**: `Edit(src/**)` matches only `<cwd>/src` and the files under it. To allow a directory name at any depth, write `Edit(**/src/**)`.
* **Deny and ask rules**: `Read(secrets/**)` matches a directory named `secrets` at any depth under the current directory, so the rule also applies to nested copies.

Every other pattern shape matches at the same depth in every rule type: `Edit(/src/**)` and `Edit(src/components/**)` match only at their anchored location, while `Edit(**/src/**)` matches at any depth.

The following example shows each pattern shape against a project with a top-level `src/` directory and a nested copy under `vendor/`:

```text theme={null}
<current-directory>/
├── src/
│   └── app.ts
└── vendor/
    └── pkg/
        └── src/
            └── lib.js
```

| Rule | Matches `src/app.ts` | Matches `vendor/pkg/src/lib.js` |
| :- | :- | :- |
| `Edit(src/**)` as an allow rule | Yes | No |
| `Edit(src/**)` as a deny or ask rule | Yes | Yes |
| `Edit(/src/**)` in any rule type | Yes | No |
| `Edit(**/src/**)` in any rule type | Yes | Yes |

> [!NOTE]
>
> In gitignore patterns, `*` matches within a single path segment and can appear at any position in the pattern, while `**` matches across directories. A pattern that matches a directory also matches the files under it, so an `Edit(src/*)` rule matches `src/deep/` and `src/deep/a.ts`.

#### Special characters and `!` negation

Claude Code reads the paths you write as gitignore patterns:

* **Parentheses**: `Edit(./Finance (2024)/**)` matches the `Finance (2024)` folder as spelled.
* **Unusable patterns**: an allow rule whose path isn't usable as a gitignore pattern doesn't approve anything.

A deny or ask pattern that starts with `!` is a gitignore negation. It carves the paths it matches out of the `path` or `./path` rules listed before it. In one settings file's `deny` list, `Read(*.env)` followed by `Read(!sample.env)` blocks every file whose name ends in `.env` at any depth, except files named `sample.env`. A `!` rule listed first carves nothing out.

The carve-out reaches only rules from the same source. A `Read(!.env)` in project settings or in `--disallowedTools` doesn't cancel a `Read(./.env)` deny from managed settings or any other settings file.

Two limits narrow what a `!` pattern can carve out:

* Claude Code reads a `!` pattern relative to the current directory even when `/`, `~/`, or `//` follows the `!`, so the pattern can't reach a rule anchored with one of those prefixes. `Read(!~/notes/public/**)` carves nothing out of `Read(~/notes/**)`.
* A carve-out can't reopen a file inside a directory that a rule blocks as a whole. With `Read(secrets/**)` and `Read(!secrets/public/**)`, Claude Code still blocks `secrets/public` along with the rest of `secrets`.

#### Symlinks

When a file path Claude requests goes through a symlink, the permission check covers two paths: the one Claude requested and the file it resolves to. This applies to symbolic links on macOS, Linux, and Windows, and to directory junctions on Windows.

##### How rules match a symlinked path

Allow and deny rules treat the requested path and the file it resolves to differently:

* **Allow rules**: apply only when both the requested path and the file it resolves to match. A read through a symlink inside an allowed directory that points outside it doesn't match the rule.
* **Deny rules**: apply when either the requested path or the file it resolves to matches. A symlink that points to a denied file is itself denied. For example, with `Read(./project/**)` allowed and `Read(~/.ssh/**)` denied, a symlink at `./project/key` pointing to `~/.ssh/id_rsa` is blocked: the target fails the allow rule and matches the deny rule.

On macOS and Linux, a deny or ask rule written through a symlinked directory with a `//`, `~/`, or `/` pattern also applies at the directory's real location. For example, on macOS, where `/etc` resolves to `/private/etc`, `Read(//etc/**)` blocks `/private/etc/hosts` too. Before v2.1.268, a deny or ask rule written through a symlinked directory didn't apply to a path given by its real location.

Grep and Glob search the directory the `path` argument resolves to. Claude Code applies `Read` deny rules to that directory.

##### Attachments through a symlink

A `Read` deny rule also covers these attachments, matching each one on either the named path or the file it resolves to. Claude Code leaves an attachment out of the conversation when a rule matches it:

* **`@`-mentions**: a file or directory you mention in your prompt. A refused file leaves nothing in the conversation, and a [directory's listing](#read-and-edit) leaves out the names a rule covers.
* **Pasted images**: an image whose path you paste or drag into the prompt in the terminal
* **Changed files**: a file Claude Code re-reads after it changes on disk
* **IDE context**: the selection and open-file context a connected IDE shares with a terminal session, on a [best-effort basis](#what-read-and-edit-rules-cover)

With [`permissions.blockReadsOutsideWorkingDirectories`](/docs/en/settings-reference#permissions-blockreadsoutsideworkingdirectories) on, or in a [`--restricted`](/docs/en/cli-reference#cli-flags) session, these attachments are also left out when they come from a path where that setting or flag refuses Claude's file reads.

This line in place of a file you `@`-mentioned means Claude Code couldn't work out where the path leads, for example because its symlinks form a loop:

```text theme={null}
Referenced <path> (not read: could not be examined)
```

Claude is told to read the path with its file tools instead, which can succeed when Claude Code only ran out of time to examine the path.

When the path's symlinks don't resolve, that read is [refused](/docs/en/errors#refusing-after-a-symlink-changed) too, so fix the link on disk or `@`-mention the file by a path that resolves.

##### Writes through a symlink

If the path Claude asks to edit or write is itself a symlink, the Edit and Write tools [refuse the write and direct Claude to the link's target](/docs/en/errors#refusing-after-a-symlink-changed).

A write can still pass through a symlink when a directory on the way to the file is a symlink, or when a Bash or PowerShell command does the writing. For those writes, what happens depends on where the file the write resolves to sits relative to your [working directories](#working-directories) and the [protected paths](/docs/en/permission-modes#protected-paths):

* **Resolves outside the working directories**: when the requested path is inside your working directories and the file it resolves to isn't, the write isn't auto-approved in [`acceptEdits` mode](/docs/en/permission-modes#auto-approve-file-edits-with-acceptedits-mode). In [auto mode](/docs/en/permission-modes#eliminate-prompts-with-auto-mode), unless an allow rule approves the write, you're prompted for it instead of the classifier deciding. The prompt names the path the write resolves to.
* **Resolves to a protected path that the requested path doesn't name**: the [protected paths table](/docs/en/permission-modes#protected-paths) gives the outcome for each permission mode, except that where the table routes the write to the classifier, this write prompts you instead.

##### Paths that can't be resolved or that change

When Claude Code can't determine where a path leads on disk, for example because symlinks on it form a loop, the Read, Edit, and Write tools [refuse the operation](/docs/en/errors#refusing-after-a-symlink-changed).

When a tool then opens the approved file, it [confirms that the path still resolves to the location the permission check approved](/docs/en/errors#refusing-after-a-symlink-changed).

#### Network paths

When Claude's file-reading tools, such as Read, Grep, and Glob, read from a network path, the read gets its own permission check. A network path is one that can reach another computer: on Windows, a UNC path such as `\\server\share\file`, and on macOS and Linux, a `/net` automount path such as `/net/fileserver/notes.txt`. Looking up such a path can contact the host it names, and on Windows that contact can send the host your credentials. Shell commands have their own check: in Manual mode, a read-only Bash or PowerShell command whose arguments include a UNC path [still prompts on Windows](#read-only-commands).

In Claude Code v2.1.292 and later, each of these leaves the prompt in place:

* **Allow rules**: a rule doesn't pre-approve the read, including a rule for the whole tool, such as `Read`
* **PreToolUse hooks**: a [hook](#extend-permissions-with-hooks) that returns `"allow"` doesn't skip the prompt
* **Auto mode**: the prompt comes to you, and the [classifier](/docs/en/permission-modes#eliminate-prompts-with-auto-mode) doesn't decide the read

In `dontAsk` mode, Claude Code denies the read instead of prompting. In `bypassPermissions` mode, and in interactive terminal sessions in plan mode with [bypass permissions](/docs/en/permission-modes#skip-all-checks-with-bypasspermissions-mode) available, the read can run without this prompt.

To read files on a network share without this prompt, give the share a local path first:

* **Windows**: map the share to a drive letter and pass the drive with `--add-dir` when you launch Claude Code, as [Working directories](#working-directories) describes. For a share mapped to `Z:`, run `claude --add-dir Z:\` in PowerShell.
* **macOS and Linux**: mount the share at a local path, such as a directory under `/mnt` or `/Volumes`, and read the files from there, as [Working directory is a network path](/docs/en/errors#working-directory-is-a-network-path) describes

### WebFetch

WebFetch rules use a `domain:` prefix and match against the hostname of the requested URL. Matching is case-insensitive, supports `*` wildcards, and strips a trailing `.` from both the rule and the hostname so `example.com.` and `example.com` are treated the same.

* `WebFetch(domain:example.com)` matches requests to `example.com` only. To also cover subdomains such as `api.example.com`, add a `WebFetch(domain:*.example.com)` rule
* `WebFetch(domain:*.example.com)` matches any subdomain at any depth, such as `api.example.com` or `a.b.example.com`, but not `example.com` itself
* `WebFetch(domain:*)` matches every domain. It isn't the same as a bare `WebFetch` rule; see [Allow or deny every fetch](#allow-or-deny-every-fetch)

In any position other than a leading `*.` or a bare `*`, the wildcard matches only the text between two dots. `WebFetch(domain:example.*)` matches `example.org`, where `*` becomes `org`, but not `example.evil.com`, where `*` would have to become `evil.com` and cross a dot.

Wildcards in `WebFetch` rules require Claude Code v2.1.172 or later to match fetches.

#### Allow or deny every fetch

A bare `WebFetch` rule is the tool name with no `domain:` part, such as `"deny": ["WebFetch"]`. Both it and `WebFetch(domain:*)` cover every URL, but Claude Code applies them differently. Only the `domain:` form in your settings also adds its domain to the sandbox's [allowed or denied domain list](/docs/en/settings-reference#sandbox-network-alloweddomains).

Each row shows what a rule does in the `allow` list and in the `deny` list:

| Rule | In `allow` | In `deny` |
| :- | :- | :- |
| `WebFetch` | Claude fetches without a permission prompt. Doesn't change which hosts sandboxed commands can reach. | Claude Code removes the `WebFetch` tool. Doesn't change which hosts sandboxed commands can reach. |
| `WebFetch(domain:*)` | Claude fetches without a permission prompt, and sandboxed commands can reach any host that your [sandbox settings](/docs/en/sandbox-reference#hosts-outside-your-allowed-domains) don't refuse. | Claude Code keeps the tool and refuses each fetch, and sandboxed commands can't reach any host. |

The two forms also differ on reads of [artifacts](/docs/en/artifacts), the pages the Artifact tool publishes on claude.ai. A bare `WebFetch` deny or ask rule doesn't apply to Artifact tool reads. A `domain:` rule covering `claude.ai` or the `*.claudeusercontent.com` content host, such as `WebFetch(domain:claude.ai)` or `WebFetch(domain:*)`, denies each read or prompts before it.

When a rule blocks a read, the denial names the rule. Before v2.1.268, a bare `WebFetch` deny rule blocked every artifact read, and a bare ask rule prompted before each one.

To let Claude fetch freely while keeping the sandbox allowlist as it is, use the bare form. This `settings.json` does that:

```json theme={null}
{
  "permissions": {
    "allow": ["WebFetch"]
  }
}
```

When you ask Claude to fetch a page, it fetches without a prompt. When you ask it to run a [sandboxed](/docs/en/sandboxing) `curl` against a host outside the sandbox allowlist, Claude Code still prompts you for that host, because the bare rule didn't add the host to the allowlist.

In [auto mode](/docs/en/permission-modes#eliminate-prompts-with-auto-mode), Claude instead names the host in the command's [per-command allowed domains](/docs/en/sandbox-reference#per-command-allowed-domains-in-auto-mode) for the classifier to review.

### MCP

To match every tool from an MCP server, write `mcp__<server>__*`. To match one tool, write its full name, `mcp__<server>__<tool>`.

* `mcp__puppeteer` matches any tool provided by the `puppeteer` server
* `mcp__puppeteer__*` uses wildcard syntax and also matches all tools from the `puppeteer` server
* `mcp__puppeteer__puppeteer_navigate` matches the `puppeteer_navigate` tool provided by the `puppeteer` server

Write allow rules for MCP tools without a [specifier](#use-specifiers-for-fine-grained-control), which a [permission update](/docs/en/hooks#permission-update-entries) calls `ruleContent`. If you add one to allow only some of a tool's calls, the rule doesn't match any call. To block some calls instead, see [Match by input parameter](#match-by-input-parameter).

For `<server>`, write the server's name the way it appears in that server's tool names. These examples show the rule to write for a name with special characters, a server from a plugin, and a name that contains `__` or ends in `_`:

* **Names with characters such as `.` or spaces**: those characters become `_`, so for a server you configured as `my.server`, write `mcp__my_server__*`
* **Servers that a plugin provides**: `<server>` takes the [plugin-scoped form](/docs/en/mcp#plugin-provided-mcp-servers), so for the `database-tools` server in a plugin named `my-plugin`, write `mcp__plugin_my-plugin_database-tools__*`
* **A `<server>` that contains `__` or ends in `_`**: write the wildcard form, `mcp__<server>__*`, with the whole name. For a server named `reports__v2`, write `mcp__reports__v2__*`. The bare `mcp__reports__v2` and the shorter `mcp__reports` don't match its tools as allow rules, because Claude Code reads both as rules for a server named `reports`.

  As a deny or ask rule, though, each of those two names also covers every tool of the `reports__v2` server. To cover a server named `reports` alone, write one rule per tool in the `mcp__reports__<tool>` form, or rename one of the servers.

If your organization has set a [claude.ai connector](/docs/en/mcp#organization-controls-on-connector-tools) tool to `ask` and that setting reaches Claude Code in your session, allow rules for that tool don't take effect. Claude Code prompts each time Claude calls that tool, even in `auto` and `bypassPermissions` modes. In `dontAsk` mode, or a `-p` run with nothing to answer the prompt, Claude Code denies the call instead.

Tools from connectors Claude Code fetches itself appear as `mcp__claude_ai_<server>__<tool>`.

In a [Cowork](https://claude.com/docs/cowork/overview) session in the Claude Desktop app, Claude runs shell commands through Cowork's `mcp__workspace__bash` tool rather than the built-in `Bash` tool, and Cowork likewise provides `mcp__workspace__web_fetch` for web fetches. Claude Code also applies deny rules that name the whole `Bash` or `WebFetch` tool to these Cowork tools, so a managed `Bash` deny rule stops Claude from running shell commands in Cowork. When Claude Code blocks such a call, the message names the Cowork tool: `Permission to use mcp__workspace__bash has been denied.` Allow rules don't carry over: Claude Code never applies a `Bash` allow rule to `mcp__workspace__bash`.

### Agent (subagents)

To stop Claude from starting a [subagent](/docs/en/sub-agents) with the [Agent tool](/docs/en/tools-reference#agent-tool-behavior), use an `Agent(AgentName)` deny rule. The rule matches one subagent by name, such as `Agent(Plan)` or `Agent(my-custom-agent)`. To stop Claude from using the Agent tool to start the [built-in subagents](/docs/en/sub-agents#built-in-subagents) or your custom subagents, use a bare `Agent` deny rule.

Set the rule in either of these places:

* **Settings**: add it to the `deny` array
* **Command line**: pass it with the `--disallowedTools` CLI flag

This example denies the Explore subagent:

```json theme={null}
{
  "permissions": {
    "deny": ["Agent(Explore)"]
  }
}
```

### Cd

`Cd` rules control which directories the [`/cd` command](/docs/en/commands) can move the session to. `Cd` is not a model-invocable tool: Claude can't call it, and the rules apply only when you run `/cd` yourself.

A bare `Cd` deny rule disables `/cd` entirely. A `Cd(<path-pattern>)` deny rule blocks matching targets. Deny rules check every spelling of the target, including each symlink hop it resolves through, so a rule written for one path also blocks targets that resolve to it.

Adding any `Cd` allow rule switches `/cd` to allowlist mode: the resolved target directory must match one of your allow rules, or `/cd` refuses. With no `Cd` rules configured, `/cd` keeps its default behavior and prompts you to trust an unfamiliar directory.

Path patterns share the `//`, `~/`, and `/` anchors from [Read and Edit rules](#read-and-edit), but matching is anchored to the whole directory path rather than gitignore-style. `*` matches exactly one path segment and `**` matches across segments. A trailing `/**` also matches its named root.

| Rule | Matches | Does not match |
| - | - | - |
| `Cd(~/code/*)` | `~/code/app` | `~/code/app/src`, `~/code` |
| `Cd(~/code/**)` | `~/code` and any directory under it | directories outside `~/code` |
| `Cd(**/node_modules)` | any `node_modules` directory at any depth under the current directory | `node_modules/pkg` |

## Extend permissions with hooks

[Claude Code hooks](/docs/en/hooks-guide) let you register custom shell commands that evaluate permissions at runtime. PreToolUse hooks run before the permission prompt. The hook output can deny the tool call, force a prompt, or skip the prompt to let the call proceed. [`EndConversation`](/docs/en/tools-reference#endconversation-tool-behavior) calls skip PreToolUse hooks.

### Precedence among rules, hooks, and mods

PreToolUse hook decisions don't bypass permission rules. Claude Code evaluates deny and ask rules regardless of what a PreToolUse hook returns: a matching deny rule blocks the call, and a matching ask rule still prompts even when the hook returned `"allow"` or `"ask"`. This preserves the deny-first precedence described in [Manage permissions](#manage-permissions), including deny rules set in managed settings.

That precedence covers hooks in settings files and in a plugin's `hooks/hooks.json`. A [mod](/docs/en/plugins/mods/overview) you install that handles the [`tool.check`](/docs/en/plugins/mods/events#approve-or-refuse-a-tool-call-before-the-user-is-asked) event answers after the `PreToolUse` hooks have run. With [managed settings](/docs/en/settings#check-what-your-organization-enforces) or a [`managed-mcp.json` file](/docs/en/managed-mcp#deploy-managed-mcp-json), or a Team or Enterprise [`/login`](/docs/en/authentication#authentication-precedence) as the session's credential, the [built-in guard](/docs/en/plugins/mods/admin#know-what-happens-by-default) loads by default. These outcomes then hold by default when Claude's call is approved by a mod that isn't [your organization's](/docs/en/plugins/mods/admin#install-your-organizations-mods):

* A call that a deny rule refuses stays refused.
* A call that an ask rule would prompt for still prompts you.
* A call that a `PreToolUse` hook or [`permissions.blockReadsOutsideWorkingDirectories`](/docs/en/settings-reference#permissions-blockreadsoutsideworkingdirectories) would prompt for still prompts you.
* A call that a `PreToolUse` hook blocked stays blocked, whichever settings file the hook comes from.
* A call that your [`--permission-prompt-tool`](/docs/en/cli-reference#cli-flags) or Agent SDK [`canUseTool` callback](/docs/en/agent-sdk/user-input#handle-tool-approval-requests) would be asked about is still put to that tool or callback.

Your setup might lack managed settings, a `managed-mcp.json` file, and a Team or Enterprise `/login` as the session's credential. In that setup, the mod can approve a call that a `PreToolUse` hook blocked, and some calls that a deny rule refuses. A session that runs on an API key or a long-lived [`CLAUDE_CODE_OAUTH_TOKEN`](/docs/en/authentication#generate-a-long-lived-token) instead isn't using that login, even when that login is stored.

In that setup, a call the mod approves can skip the prompt from an ask rule, a `PreToolUse` hook, or `permissions.blockReadsOutsideWorkingDirectories`. It can also skip your `--permission-prompt-tool` or `canUseTool` callback. Auto mode, plan mode, and `dontAsk` mode each add an outcome of their own in that setup:

* **[Auto mode](/docs/en/permission-modes#eliminate-prompts-with-auto-mode)**: a call the mod approves can run without a classifier check.
* **[Plan mode](#hook-approvals-in-plan-mode)**: the mod can't approve a call that isn't read-only, such as a file edit or a shell command that writes.
* **[`dontAsk` mode](/docs/en/permission-modes#allow-only-pre-approved-tools-with-dontask-mode)**: the mod can approve a call that nothing but the mode would deny.

See [Decide whether to trust a mod](/docs/en/plugins/mods/overview#decide-whether-to-trust-a-mod), or [Manage mods for your organization](/docs/en/plugins/mods/admin#know-what-happens-by-default) if you deploy managed settings.

Don't rely on a permission rule to stop a [tool call a mod makes itself](/docs/en/plugins/mods/reference#mods-api-methods).

For a [tool that requires user interaction](/docs/en/permission-modes#actions-no-mode-auto-approves), such as `AskUserQuestion` or an MCP tool marked `requiresUserInteraction`, a mod's `tool.check` approval doesn't skip the prompt. Requires Claude Code v2.1.292 or later. MCP tools marked [`requiresUserInteraction`](/docs/en/mcp#require-approval-for-a-specific-tool) also still prompt when a hook returns `"allow"`, as do reads from [network paths](#network-paths) and connector tools [your organization set to `ask`](/docs/en/mcp#organization-controls-on-connector-tools) in sessions where that setting reaches Claude Code.

A blocking hook also takes precedence over allow rules. A hook that exits with code 2 stops the tool call before permission rules are evaluated, so the block applies even when an allow rule would otherwise let the call proceed. To run all Bash commands without prompts except for a few you want blocked, add `"Bash"` to your allow list and register a PreToolUse hook that rejects those specific commands. See [Block edits to protected files](/docs/en/hooks-guide#block-edits-to-protected-files) for a hook script you can adapt.

### Hook approvals in plan mode

In [plan mode](/docs/en/permission-modes#analyze-before-you-edit-with-plan-mode), apart from `ExitPlanMode`, your `PreToolUse` hook's `"allow"` has no effect on a file edit or another call that isn't read-only. You get the same prompt, block, or approval the call would get with no hook, and Claude Code still applies any `updatedInput` the hook returns. If the hook answers [`ExitPlanMode`](/docs/en/hooks#allow-with-updatedinput) with `"allow"` and `updatedInput`, that tool still runs without a prompt.

In plan mode, a mod that handles `tool.check` also can't approve a file edit or another call that isn't read-only, though it can still block such a call. To lift this limit on hook and mod approvals, [approve the plan](/docs/en/permission-modes#review-and-approve-a-plan) or switch to another permission mode.

### Hook approvals in auto mode

In [auto mode](/docs/en/permission-modes#eliminate-prompts-with-auto-mode), a `PreToolUse` hook in a settings file or a plugin's `hooks/hooks.json` can approve a tool call that the [classifier](/docs/en/permission-modes#how-the-classifier-evaluates-actions) would block. For example, if your hook returns `"allow"` for an `rm -rf` command, the command can run without the classifier's approval.

To let auto mode decide on the calls that your hook doesn't deny, [exit 0 with no output](/docs/en/hooks#how-a-hook-resolves) instead of returning `"allow"`.

#### Skill, command, and subagent hooks in auto mode

In [auto mode](/docs/en/permission-modes#eliminate-prompts-with-auto-mode), Claude Code ignores an `"allow"` from a `PreToolUse` or `PermissionRequest` hook in a skill, command, or subagent. These hooks can still deny a call, and an [`"allow"` with `updatedInput`](/docs/en/hooks#allow-with-updatedinput) still works for `AskUserQuestion` and `ExitPlanMode`. This limit requires Claude Code v2.1.345 or later.

To lift this limit for a hook you trust, move the hook to a [settings file](/docs/en/hooks#hook-locations). If your organization blocks your own hooks, ask an administrator to add the hook to managed settings.

> [!WARNING]
>
> After the move, the hook runs on matching calls whether or not its skill, command, or subagent is active, and a call that it allows can skip the [classifier](/docs/en/permission-modes#how-the-classifier-evaluates-actions).

## Working directories

By default, Claude has access to files in the directory where you started it. That directory is the session's primary working directory until the session moves to a new one, such as when you run [`/cd`](#move-the-session-to-another-directory) or work in a [worktree](/docs/en/worktrees). You can give Claude access to more directories:

* **During startup**: use `--add-dir <path>` CLI argument
* **During session**: use `/add-dir` command
* **Persistent configuration**: add to `additionalDirectories` in [settings files](/docs/en/settings#where-settings-live)

Files in additional directories follow the same permission rules as the original working directory: they become readable without prompts apart from the [network path](#network-paths) check, and file editing permissions follow the current permission mode.

You can't add most [network paths](/docs/en/errors#working-directory-is-a-network-path), such as the UNC share `\\server\share`, as working directories, because looking one up can contact the host it names. On Windows, map the share to a drive letter instead and pass the drive with `--add-dir` at launch.

> [!NOTE]
>
> If you use `claude --add-dir` or `/add-dir` in an interactive terminal session to add a folder your [workspace trust](#project-allow-rules-and-workspace-trust) doesn't cover, Claude Code asks you to trust it first. Requires Claude Code v2.1.326 or later.

In background sessions on macOS, the session host requests access to protected folders such as `~/Desktop`, `~/Documents`, and `~/Downloads` separately from your terminal when Claude needs to read or write files there; if reads there fail with `Operation not permitted`, see [how to grant folder access to background sessions](/docs/en/agent-view#background-sessions-can’t-read-desktop-documents-or-downloads-on-macos).

### Block file-tool reads and writes outside the working directories

To make Claude's file tools refuse paths outside the working directories in every permission mode, including `bypassPermissions`, set one or both of these keys to `true`:

* **[`permissions.blockReadsOutsideWorkingDirectories`](/docs/en/settings-reference#permissions-blockreadsoutsideworkingdirectories)**: the file tools refuse reads there, apart from files Claude Code itself needs. The key doesn't limit which files [an MCP server opens](#limit-file-access-through-mcp-servers).
* **[`permissions.blockWritesOutsideWorkingDirectories`](/docs/en/settings-reference#permissions-blockwritesoutsideworkingdirectories)**: the `Write`, `Edit`, and `NotebookEdit` tools refuse writes there, apart from some of Claude Code's own files such as plan files. The key doesn't limit shell commands, MCP tools, or the programs hooks run, so use [sandboxing](/docs/en/sandboxing) to limit where shell commands write. Requires Claude Code v2.1.314 or later.

To keep one outside directory reachable while either key is `true`, [add it as a working directory](/docs/en/settings-reference#let-one-directory-through-the-read-or-write-block).

### Move the session to another directory

To move the session to a different primary working directory, rather than [adding a directory](#working-directories) alongside the current one, run `/cd <path>`. Claude Code keeps the conversation, loads the new directory's `CLAUDE.md`, and prompts you to [trust the workspace](#project-allow-rules-and-workspace-trust) if you haven't worked in it before. Afterward, Claude Code [finds the moved session](/docs/en/sessions#where-the-session-picker-looks) when you run `--resume` from the new directory.

As soon as you move, Claude Code applies the new directory's project configuration:

* Its project settings, including their permission rules and [hooks](/docs/en/hooks)
* Its [`.mcp.json` servers](/docs/en/mcp#project-scope), subject to the same [server approval](/docs/en/mcp#project-server-approvals-and-workspace-trust) as at startup, and the [local-scope](/docs/en/mcp#local-scope) MCP servers you registered in it
* The [plugins](/docs/en/plugins/overview) its settings enable, apart from [ones that need an install](/docs/en/plugins/loading#enabled-in-project-settings-but-not-installed)
* Its [skills](/docs/en/skills#discovery-from-parent-and-nested-directories) and [subagents](/docs/en/sub-agents)
* Its [`env`](/docs/en/settings-reference#env) values, applied on top of the environment variables from the previous directory's settings, which stay in effect

Claude Code also disconnects the previous directory's project and [local-scope](/docs/en/mcp#local-scope) MCP servers, and the servers of [plugins](/docs/en/mcp#plugin-provided-mcp-servers) that are no longer enabled after the move. It replaces the previous directory's [additional directories](#working-directories) with the new directory's, and keeps the directories you added for this session with `--add-dir` or `/add-dir`.

When the new directory isn't trusted yet, Claude Code lists in the trust prompt the allow rules, additional directories, hooks, and helper commands the directory's settings would activate, so you can review them before you accept. If you decline, the session stays where it is. Before v2.1.246, `/cd` didn't apply the new directory's settings, hooks, MCP servers, or skills until you resumed the session, and its trust prompt didn't list what the directory's settings would activate.

Restrict or disable `/cd` targets with [`Cd` permission rules](#cd).

### Additional directories grant file access, not configuration

Adding a directory extends where Claude can read and edit files. It doesn't make that directory a full configuration root: most `.claude/` configuration is not discovered from additional directories, though a few types are loaded as exceptions.

These exceptions apply to directories added with the `--add-dir` flag or the `/add-dir` command, including directories the Agent SDK adds through the flag. To load skills, commands, and subagents from a `permissions.additionalDirectories` entry, [list the directory in `.claude/settings.local.json`](#load-skills-from-a-listed-directory) on Claude Code v2.1.349 or later.

The Agent SDK's [`additionalDirectories`](/docs/en/agent-sdk/typescript#options) option in TypeScript and [`add_dirs`](/docs/en/agent-sdk/python#claudeagentoptions) option in Python receive the exceptions too, even though the TypeScript option shares its name with the settings key. The SDK passes each entry to Claude Code as `--add-dir`, so those directories behave like flag-added directories. Skills, commands, and subagents from any flag-added directory load through the `project` [setting source](/docs/en/agent-sdk/claude-code-features#control-filesystem-settings-with-settingsources), so they don't load when you exclude that source with [`--setting-sources`](/docs/en/cli-reference) on the CLI or `settingSources` in the SDK, and [bare mode](/docs/en/headless#start-faster-with-bare-mode) skips the commands and subagents among them.

The following configuration types are loaded from `--add-dir` directories:

| Configuration | Loaded from `--add-dir` |
| :- | :- |
| [Skills](/docs/en/skills) in `.claude/skills/` | Yes, with live reload |
| [Command files](/docs/en/skills#where-skills-live) in `.claude/commands/` | Yes, without live reload. When the added directory and your project both define a command with the same name, Claude Code runs your project's command |
| [Subagents](/docs/en/sub-agents) in `.claude/agents/` | Yes, without live reload |
| [Settings](/docs/en/settings) in `.claude/settings.json` and `.claude/settings.local.json` | `enabledPlugins` and [`extraKnownMarketplaces`](/docs/en/settings-reference#extraknownmarketplaces) keys only. For when Claude Code skips them, see [Enabled in an `--add-dir` directory but not loaded](/docs/en/plugins/loading#enabled-in-an-add-dir-directory-but-not-loaded) |
| [CLAUDE.md](/docs/en/memory) files, `.claude/rules/`, and `CLAUDE.local.md` | Only when `CLAUDE_CODE_ADDITIONAL_DIRECTORIES_CLAUDE_MD=1` is set. `CLAUDE.local.md` additionally requires the `local` setting source, which is enabled by default |

To load the skills, commands, and subagents from a subdirectory of your [primary working directory](#working-directories) mid-session, run `/add-dir` with that subdirectory's path. Claude Code loads them for the rest of the session without adding a working directory. This requires Claude Code v2.1.257 or later.

#### Load skills from a directory listed in `settings.local.json`

You can load skills, commands, and subagents from a directory you list in `.claude/settings.local.json` when the directory is outside your other [working directories](#working-directories). You need Claude Code v2.1.349 or later.

If your project isn't in a Git repository, or Git has ever tracked `.claude/settings.local.json`, pass the directory with the `--add-dir` flag. Otherwise, list the directory, then trust it and your project:

1. List the directory under `permissions.additionalDirectories` in your project's `.claude/settings.local.json` file. Skip this step if you saved the directory in this project with **Yes, and remember this directory** in `/add-dir`.
2. Start Claude Code in the listed directory and accept the [trust dialog](#project-allow-rules-and-workspace-trust) if it appears.
3. Start Claude Code in your project. If the trust dialog appears, accept it, then restart Claude Code.

#### Where output styles, hooks, and local settings load from

Claude Code discovers output styles from the current working directory and its parents, your user directory at `~/.claude/`, and managed settings. Hooks and other `.claude/settings.json` keys load from the current working directory's `.claude/` folder with no parent-directory fallback, alongside your user `~/.claude/settings.json` and managed settings.

`.claude/settings.local.json` loads from the git repository root instead, even when you start Claude Code in a subdirectory, except where Claude Code [doesn't use the repository root](/docs/en/settings#where-claude-code-looks-for-each-file), such as on Windows.

To share that configuration across projects, use one of these approaches:

* **User-level configuration**: place files in `~/.claude/agents/`, `~/.claude/output-styles/`, or `~/.claude/settings.json` to make them available in every project
* **Plugins**: package and distribute configuration as a [plugin](/docs/en/plugins/overview) that teams can install
* **Launch from the config directory**: run Claude Code from the directory containing the `.claude/` configuration you want

## How permissions interact with sandboxing

Permissions and [sandboxing](/docs/en/sandboxing) work together:

* **Permissions** control which tools Claude Code can use and which files or domains it can access. They apply to Bash, Read, Edit, WebFetch, MCP, and other tools. A deny or ask rule can't block [`EndConversation`](/docs/en/tools-reference#endconversation-tool-behavior) while any other tool remains.
* **Sandboxing** provides OS-level enforcement that restricts shell commands' filesystem and network access. It applies to Bash, PowerShell, and [Monitor](/docs/en/tools-reference#monitor-tool) tool commands and their child processes, and it [isn't a security boundary](/docs/en/sandboxing).

Claude Code merges paths and domains from sandbox settings and from [permission rules in your settings](/docs/en/sandbox-reference#permission-rules) into the final sandbox configuration.

When you enable sandboxing and set [`sandbox.autoAllowBashIfSandboxed`](/docs/en/settings-reference#sandbox-autoallowbashifsandboxed) to `true`, sandboxed Bash commands run without prompting. That applies even with a bare `Bash` ask rule or the [equivalent `Bash(*)` form](#match-all-uses-of-a-tool): the sandbox substitutes for that whole-tool prompt.

In [plan mode](/docs/en/permission-modes#analyze-before-you-edit-with-plan-mode), Claude Code skips this substitution. Without an ask rule, the [built-in read-only commands](#read-only-commands) still run without prompting, and any other shell command goes through the regular permission flow while you are still planning; see [plan mode](/docs/en/permission-modes#analyze-before-you-edit-with-plan-mode) for how Claude Code gates commands there. With a bare `Bash` ask rule, every Bash command prompts, including sandboxed read-only commands, the same as outside sandboxing.

These checks still apply:

* Content-scoped ask rules like `Bash(git push *)` still force a prompt
* Other sandboxed commands can go through the regular permission flow too, as [Auto-allow mode](/docs/en/sandbox-setup#auto-allow-mode) describes

Commands that won't run sandboxed, such as excluded commands, respect the bare `Bash` ask rule as usual. See [sandbox modes](/docs/en/sandbox-setup#sandbox-modes) to change this behavior.

In [auto mode](/docs/en/permission-modes#eliminate-prompts-with-auto-mode), `sandbox.autoAllowBashIfSandboxed` doesn't approve commands, so a bare `Bash` ask rule applies to every Bash command. This requires Claude Code v2.1.345 or later. To let the [classifier](/docs/en/permission-modes#how-the-classifier-evaluates-actions) decide instead, remove the rule or narrow it to specific commands, such as `Bash(git push *)`.

## Managed settings

For organizations that need centralized control, administrators deploy managed settings, which rank above user and project settings. A developer can still [change or add to some values](/docs/en/managed-settings#what-a-developer-can-change). Server-managed settings are a client-side control: [Security considerations](/docs/en/server-managed-settings#security-considerations) lists cases where a session doesn't apply them. [Deploy managed settings](/docs/en/managed-settings) covers the delivery mechanisms, precedence within the managed tier, and the [keys that only managed settings can set](/docs/en/managed-settings#managed-only-settings).

Administrators can set the managed-only [`allowManagedPermissionRulesOnly`](/docs/en/settings-reference#allowmanagedpermissionrulesonly) key to limit which permission rules from developers' settings apply.

`disableBypassPermissionsMode` is typically placed in managed settings to enforce organizational policy, but it works from any scope. A user can set it in their own settings to lock themselves out of bypass mode.

## Settings precedence

By default, Claude Code [combines the permission rules](/docs/en/settings#lists-merge-instead-of-overriding) from every settings level and from command line arguments, apart from [allow rules that wait for workspace trust](#project-allow-rules-and-workspace-trust). To see which rule decides, check the [evaluation order](#manage-permissions).

If a tool is denied at any level, no other level can allow it. For example, a managed settings deny can't be overridden by `--allowedTools`, and `--disallowedTools` can add restrictions beyond what managed settings define.

The same holds across settings scopes: if user settings allow a permission and project settings deny it, the deny rule blocks it. The reverse is also true: a user-level deny blocks a project-level allow, because deny rules from any scope are evaluated before allow rules.

This precedence is between settings files and command line arguments. For whether a deny rule holds over a [mod](/docs/en/plugins/mods/overview) you install, see [Extend permissions with hooks](#extend-permissions-with-hooks).

Embedding hosts can supply additional managed policy via the SDK `managedSettings` option, including permission allow rules unless the admin sets the `allowManaged*Only` locks; [Deliver policy to Claude Desktop sessions](/docs/en/claude-apps-gateway#deliver-policy-to-claude-desktop-sessions) covers when embedder policy applies at all.

## Project allow rules and workspace trust

`permissions.allow` rules and `permissions.additionalDirectories` entries in a project's `.claude/settings.json` grant capability, so Claude Code applies them only after you accept the [workspace trust dialog](/docs/en/security#additional-safeguards) for that folder. `deny` and `ask` rules aren't affected, since they only restrict.

### How workspace trust works

Once you trust a folder, its files can run commands on your computer, such as through [hooks](/docs/en/hooks#workspace-trust) and the [`apiKeyHelper`](/docs/en/settings-reference#apikeyhelper) setting. Before you trust a repository you didn't write, read each `.claude/` folder and `.mcp.json` file in it, including those in subdirectories.

A repository stays trusted when you switch branches.

Claude Code keys and stores the trust you accept according to where you start it:

* In a repository, Claude Code keys the trust on the git repository root. The trust applies when you run `claude` anywhere in the repository apart from a git repository nested inside it, such as a submodule. In a [worktree](/docs/en/worktrees) of a standard clone, it uses the main checkout's root.
* Outside a repository, Claude Code keys the trust on the directory you started it from. The trust applies when you run `claude` in any subdirectory apart from a nested git repository, such as a clone. In an interactive terminal session, each subdirectory where the trust applies counts as a folder whose parent you trusted. That trust doesn't extend to the allow rules or additional directories in the subdirectory's `.claude/settings.json`.

If you accept the dialog in your home directory itself, Claude Code doesn't save the trust. See the [additional safeguards](/docs/en/security#additional-safeguards) note.

The VS Code extension asks for the same trust, in a dialog titled `Trust this folder in Claude Code?`, before it starts a session. Claude Code shows the trust dialog in interactive terminal sessions, but not in `claude -p` or SDK sessions. For what Claude Code uses in those sessions, or when you trusted only a parent folder, see [What runs before you trust a folder](#what-runs-before-you-trust-a-folder).

### Workspace trust for background sessions

Before Claude Code starts or restarts a [background session](/docs/en/agent-view), it checks workspace trust for the directory the session runs in.

When you run `claude --bg` in a directory you haven't trusted, one of these happens:

* **From a terminal**: the trust dialog appears, and the session starts once you accept it.
* **From a script, or anywhere else a dialog can't appear**: the command exits with a [`Workspace not trusted`](/docs/en/errors#workspace-not-trusted-when-dispatching-a-background-session) error.

### When your local settings file needs trust

`.claude/settings.local.json` is normally your own file, so Claude Code applies its allow rules and additional directories without the trust step. When the file is tracked in git, or `.claude` is a symlink, Claude Code treats it as repository-supplied instead and holds its rules until you trust the folder.

Claude Code runs git to tell the two apart, and it runs git only once you've trusted the folder: you accepted the trust dialog for it or for a parent directory whose trust extends to it, or you're in a `-p` or SDK session, which counts as accepted. Until then, where you started Claude Code decides what happens to the file's rules:

* **In your configuration home:** Claude Code applies that folder's `.claude/settings.local.json` right away without running git. Your configuration home is your home directory, or a directory whose `.claude` subdirectory you've set as [`CLAUDE_CONFIG_DIR`](/docs/en/env-vars#variables). If that `CLAUDE_CONFIG_DIR` directory sits inside a git repository and Claude Code [keeps your local settings at the repository root](/docs/en/settings#where-claude-code-looks-for-each-file) instead, it holds the rules like anywhere else.
* **Anywhere else:** Claude Code holds the file's rules like project settings. Once the check has run, Claude Code applies the rules of an untracked file, or of a file in a directory outside any git repository, even though you haven't trusted that exact folder.

> [!NOTE]
>
> The configuration-home exception skips only the trust step. `~/.claude/settings.local.json` is still [local scope](/docs/en/settings#compare-the-scope-of-each-settings-file), so Claude Code reads it only in sessions you start in your home directory itself, not in every project. To apply permission rules across all your projects, add them to your user settings instead: `~/.claude/settings.json`, or `$CLAUDE_CONFIG_DIR/settings.json` when `CLAUDE_CONFIG_DIR` is set.

### What runs before you trust a folder

Until you trust a project, Claude Code uses only part of the project's configuration. You can start a session before you trust the project, for example:

* **You trusted only a parent folder**: you start an interactive terminal session outside a git repository, in a subfolder of the folder you trusted.
* **You run `claude -p` or the SDK**: you start the session in a repository you haven't trusted or, outside a repository, in a folder you haven't trusted directly.

The following table shows whether Claude Code uses some common parts of the project's configuration in each case.

| What the repository supplies | You trusted only a parent folder | `claude -p` or the SDK, folder never trusted |
| :- | :- | :- |
| [Hooks](/docs/en/hooks) in settings files, the [`env`](/docs/en/settings-reference#env) block and helper commands such as [`apiKeyHelper`](/docs/en/settings-reference#apikeyhelper), and a project skill's [hooks](/docs/en/hooks#hooks-in-skills-and-agents) and [`allowed-tools`](/docs/en/skills#pre-approve-tools-for-a-skill) | Used | Used |
| `permissions.allow` rules and `additionalDirectories` in `.claude/settings.json` | Not used until you accept the trust dialog, which appears again | Not used. Claude Code prints a [`this workspace has not been trusted`](/docs/en/errors#workspace-has-not-been-trusted) warning to stderr |
| Frontmatter hooks in a project [subagent](/docs/en/sub-agents#hooks-in-subagent-frontmatter), a project [`@skills-dir` plugin](/docs/en/plugins/loading#plugins-shared-through-a-repository), and [`extraKnownMarketplaces`](/docs/en/settings-reference#extraknownmarketplaces) entries from the repository or an `--add-dir` directory | Not used, and no dialog is offered | Not used |
| Inline [`mcpServers`](/docs/en/sub-agents#scope-mcp-servers-to-a-subagent) in the frontmatter of a subagent from the repository or an `--add-dir` directory | Not used, and no dialog is offered | Not used |
| Servers in `.mcp.json`, including ones the repository [approves in its own settings](/docs/en/mcp#project-server-approvals-and-workspace-trust) | Claude Code asks you before connecting them. The repository's own approvals don't count | Connected without asking, approved or not. The SDK loads them only when `settingSources` includes project settings. `claude mcp list` in the same folder still reports such a server as pending |
| A [`headersHelper`](/docs/en/mcp#trust-a-folder-before-its-headershelper-runs) on a server in `.mcp.json` | Not run until you accept the trust dialog, which appears again. Claude Code connects the server with its static `headers` alone until then | Not run. Claude Code connects the server with its static `headers` alone and prints a [`headersHelper not run`](/docs/en/errors#headershelper-not-run) line per server to stderr |

If you start a [Remote Control](/docs/en/remote-control) session in a subfolder of the directory `claude remote-control` serves, the `claude -p` column applies unless you trusted that subfolder or its repository.

For the rows that need this exact folder trusted, trust it by hand: set `projects["<path>"].hasTrustDialogAccepted` to `true` in `~/.claude.json`, where `<path>` is the repository root, or the folder itself outside a repository. Claude Code prints the exact key in the debug log line for a skipped subagent hook or inline MCP server, in the stderr warning for skipped allow rules, and in the `headersHelper not run` line for a skipped helper.

Before you run `claude -p` in a repository you didn't write, decide what it may run on your machine:

* Pass `--setting-sources user`, or set the SDK's `settingSources` without project settings, so Claude Code reads neither the project's settings files nor its `.mcp.json`
* Start with [`--bare`](/docs/en/headless#start-faster-with-bare-mode) so Claude Code skips hooks, skills, custom commands, subagents, and `.mcp.json` servers from the project. The project's `env` block and helpers such as `awsAuthRefresh` in its settings files still apply, and Claude Code reads `apiKeyHelper` only from `--settings`
* Pass `--settings '{"disableAllHooks": true}'` to [turn hooks off](/docs/en/hooks#disable-or-remove-hooks) for that run. Setting it in your user settings alone isn't enough, because the repository's project settings take precedence over yours and can set it back to `false`
* Add a [`disabledMcpjsonServers`](/docs/en/settings-reference#disabledmcpjsonservers) entry to reject a `.mcp.json` server by name

## Example configurations

This [repository](https://github.com/anthropics/claude-code/tree/main/examples/settings) includes starter settings configurations for common deployment scenarios. Use these as starting points and adjust them to fit your needs.

## See also

* [All settings](/docs/en/settings-reference#permission-settings): every settings key, including the permission keys
* [Configure auto mode](/docs/en/auto-mode-config): tell the auto mode classifier which infrastructure your organization trusts
* [Sandboxing](/docs/en/sandboxing): OS-level filesystem and network isolation for Bash commands
* [Authentication](/docs/en/authentication): set up user access to Claude Code
* [Security](/docs/en/security): security safeguards and best practices
* [Hooks](/docs/en/hooks-guide): automate workflows and extend permission evaluation