# Test plugins with evals
Source: https://code.claude.com/docs/en/plugin-evals

Write eval cases for your Claude Code plugin, run them with claude plugin eval, grade the results, compare against a no-plugin baseline, and gate CI on the score.

The `claude plugin eval` shell command runs your [plugin](/docs/en/plugins/overview) against a suite of test cases and scores the results. Each case is a realistic prompt plus one or more graders. A grader is a pass/fail check on what Claude produced, such as a regex over the reply, whether a particular tool was called, or a rubric that a second model judges the reply against.

You don't have to write the suite manually. `claude plugin eval init` asks you about your plugin, proposes the cases and graders, tries them, and writes the files. You can also ask Claude to do the same from a session you already have open.

Use evals to:

* Measure how reliably your plugin leads Claude to produce the right outcome
* Catch regressions when you change the plugin or a new model is released
* See what the plugin contributes compared with no plugin

This page is for plugin and skill authors who have a working plugin and want to test its behavior, and for teams that gate plugin changes in CI. For iterating on one skill inside a Claude Code conversation, the [skill-creator plugin](/docs/en/skills#run-evals-with-skill-creator) runs a similar comparison with its own `evals/evals.json` format, and neither tool reads the other's case files. To create a plugin, see [Create a plugin](/docs/en/plugins/create); to check a plugin's files for syntax and schema errors rather than its behavior, use [`claude plugin validate`](/docs/en/plugins/cli-reference#plugin-validate).

> [!NOTE]
>
> Every eval run and every judge grader is a real model call on your account, counted against your plan's usage or your API bill, so check the [requirements](#requirements) first. Then [create your first eval suite](#create-your-first-eval-suite), or go to [Run evals in CI](#run-evals-in-ci) if you already have one.

## Requirements

To run plugin evals you need:

* Claude Code v2.1.269 or later. Run `claude --version` to check and `claude update` to upgrade.
* Git 2.31 or later, if git is installed. Run `git --version` to check. With an older git, `claude plugin eval` [stops before running any case](#git-is-too-old-for-claude-plugin-eval). Without git, it runs normally.
* A plugin directory with a `plugin.json` or `.claude-plugin/plugin.json` manifest, or a [skills-directory plugin](/docs/en/plugins/loading#plugins-shared-through-a-repository).
* The same authentication and model provider your normal Claude Code sessions use. Eval runs, judge-scored graders, and `claude plugin eval init` call the model with your credentials, so they count against your plan's usage limits or your API bill. When the command reports a cost, the figure is a [list-price estimate](/docs/en/costs) of those calls. If you run Claude Code on Amazon Bedrock, Google Cloud's Agent Platform, or Microsoft Foundry, run the suite from a shell that exports the same provider variables as your normal sessions, because each run inherits them from that shell as the [`env` field](#prompt-md-fields) describes.

## How an eval run works

An eval suite lives in a directory called `evals/` inside your plugin, laid out as [Write and refine cases](#write-and-refine-cases) shows. Each case is its own subdirectory with a [prompt](#set-run-limits-and-tools-in-prompt-md) and one or more [graders](#grade-the-result). The prompt is something a person using your plugin might type, such as a request one of its skills should handle.

### What happens in a run

For each run of a case, Claude Code starts a fresh, [isolated](#how-runs-are-isolated) [non-interactive session](/docs/en/headless) with your plugin loaded. It sends the prompt and lets Claude work until Claude finishes or hits the case's turn or time limit. Each grader then checks the final reply, the transcript, or a file Claude created, and passes or fails.

### How a case is scored

One run of a non-deterministic agent tells you little, so each case runs three times by default. A run's score is the fraction of its graders that passed, weighted if you set weights, and the case's score is the mean across its runs. A case passes when its score meets the [`--threshold`](#command-options), `1.0` by default.

In model calls, a suite makes roughly cases × runs agent runs with the plugin and the same number again for the [no-plugin baseline](#the-no-plugin-baseline), plus three short judge calls per `llm` or `baseline` grader per run.

### The no-plugin baseline

A high score on its own doesn't tell you the plugin helped, because Claude might do as well without it. To separate the two, a case's runs are repeated without it, which produces two scores, `WITH` and `W/OUT`. Their difference, `Δ`, is what the plugin contributed. If a case scores 1.0 both with and without the plugin, the plugin isn't what made it pass.

The two sets of runs are called the with-arm and the without-arm; [Score against the no-plugin baseline](#compare-against-a-no-plugin-baseline) covers which cases run the with-arm only and how graders are scored across the two arms.

## Create your first eval suite

This walkthrough writes one case for your own plugin, runs it, and reads the result. Before you start, make sure you have:

* Claude Code v2.1.269 or later and the other [requirements](#requirements)
* A terminal open at your plugin's root directory, the one containing `plugin.json` or `.claude-plugin/plugin.json`
* One skill in the plugin you want to test, and a request a user would type that should trigger it

**1. Create the cases**

From the plugin root, run:

```bash theme={null}
claude plugin eval init
```

If Claude Code doesn't already trust this directory it first asks `Trust this plugin directory?`; answer `y`.

An interactive Claude Code session then opens. Claude reads your plugin and asks you what a good result looks like, proposes prompts that should and shouldn't trigger the plugin, designs graders for each, runs them once as a trial to check they behave, and writes one case directory per prompt under `evals/`, each named after its prompt.

When Claude tells you the suite is ready, exit that session with `/exit` or Ctrl+D to return to your shell.

If you already have a Claude Code session open at the plugin root, you can instead ask Claude there to run `claude plugin eval init`. Claude runs the command and then asks you the same questions in that conversation.

If you'd rather write a case yourself to see exactly what the files contain, follow [Write a case manually](#write-a-case-manually) and come back here to run it.

**2. Run the suite**

Back at your shell in the plugin root, run every case under `evals/`:

```bash theme={null}
claude plugin eval .
```

You already trusted this directory during step 1, so the run starts immediately. If you wrote the case manually instead, the run first asks `Trust this plugin directory? [y/N]`; answer `y`. [What a run can access](#security) explains what you're agreeing to.

Each case runs three times with your plugin and three times without it, so one case is six runs. A progress line prints as each run finishes, with that run's score and each grader's verdict.

**3. Read the summary**

When the suite finishes you see a summary table, followed by where the report went:

```text theme={null}
CASE        WITH  W/OUT Δ      RUNS COST    NOTES
first-case  1.00  0.33  +0.67  6    $0.61

1 case(s) · mean Δ +0.67 · 74s · $0.61
Report: /Users/you/my-plugin/evals/results/2026-09-10T17-02-11-482Z/report.html
Published: https://claude.ai/... · keep local next time with --no-publish
```

`WITH` is the case's score with your plugin loaded, `W/OUT` is the score without it, and a positive `Δ` means the plugin raised the score. `COST` is a list-price estimate of the model calls, and `NOTES` shows the highest-weight failing grader's explanation, or the run's error, from the with-arm.

**4. Open the report and iterate**

Open the `Published:` URL, or the `Report:` path when no `Published:` line appears, to see each grader's verdict and explanation for every run, and for `llm` graders the judge's votes and the excerpt it judged. The `Published:` line appears only when your account can [publish reports](#html-report).

The most common first finding is a `Δ` near zero with the case's `tool_used: Skill` grader failing, which means Claude isn't choosing your skill on natural phrasing. Adjust the skill's [`description`](/docs/en/skills#frontmatter-reference), run `claude plugin eval .` again, and compare.

To iterate on one case with fewer runs, run a single arm once. A single run is noisy, so confirm any change at the default three runs before you trust it. With one arm the table shows `SCORE` and `PASS%` columns instead of `WITH`, `W/OUT`, and `Δ`:

```bash theme={null}
claude plugin eval . --case <case-name> --runs 1 --ablation none
```

Replace `<case-name>` with one of the directory names under `evals/`.

## Write and refine cases

The cases `claude plugin eval init` writes are plain files you can open, change, and add to. A case is a directory under the plugin's eval directory that contains a `prompt.md`, a `case.yaml`, or both. Give each case at least one grader, as a `graders/<name>.md` file or a `graders:` entry in `case.yaml`, because a case without one fails to load. To group cases, nest them under a directory that isn't itself a case; anything inside a case directory, such as `graders/` and fixture files, belongs to that case.

This is the layout `claude plugin eval init` writes and the one to use for new suites. The [eval suite reference](#eval-suite-reference) has the complete tree, including mocks and results:

```text theme={null}
my-plugin/
├── .claude-plugin/plugin.json
├── skills/...
└── evals/
    ├── first-case/
    │   ├── prompt.md          # frontmatter: case fields; body: the prompt
    │   ├── graders/
    │   │   ├── criteria.md    # frontmatter: type + options; body: rubric or pattern
    │   │   └── skill-fired.md
    │   └── case.yaml          # optional: only for context.* fields
    ├── ignores-unrelated-request/
    │   └── ...
    └── results/               # written by each run; add to .gitignore
```

### Write a case manually

Having Claude write the cases with `claude plugin eval init` is the recommended path. To write one yourself instead, start from a blank template. The following command writes a case named `first-case` with a placeholder `prompt.md` and one placeholder grader, and runs nothing:

```bash theme={null}
claude plugin eval init --bare first-case
```

```text theme={null}
evals/first-case/
├── prompt.md            # the prompt sent to Claude, plus run limits
└── graders/
    └── criteria.md      # one grader: how to score the result
```

In `prompt.md` you write the message Claude receives in each run, and set the run's limits and the tools the case may use in its frontmatter. Open `evals/first-case/prompt.md` and replace the placeholder body with a request one of your skills should handle, phrased the way a user would type it rather than naming the skill. This example is for a skill that drafts commit messages; use your own request:

```markdown theme={null}
---
max_turns: 10
allowed_tools: [Read, Glob, Grep, Skill]
---

Write me a commit message for this change: I renamed getUser to fetchUser and updated the three call sites.
```

Each run starts in an empty working directory, so put whatever the task needs in the prompt itself, or [set up the workspace](#add-setup-or-history-with-case-yaml) first.

The [full list of frontmatter fields](#prompt-md-fields) covers the model, timeout, tags, and environment variables.

Each file under `graders/` is one check applied after the run. Open `evals/first-case/graders/criteria.md` and replace the placeholder with a rubric for the judge model, written as concrete PASS and FAIL conditions:

```markdown theme={null}
---
type: llm
---

PASS if <what a correct response contains>.
FAIL if <what a wrong or missing response looks like>.
```

Then add a second grader that checks whether your skill is what produced the answer. Create `evals/first-case/graders/skill-fired.md`, replacing `your-skill-name` with the skill's directory name under `skills/`, which is the name Claude invokes it by:

```markdown theme={null}
---
type: tool_used
tool: Skill
input_match: '"skill"\s*:\s*"(?:[\w-]+:)?your-skill-name"'
---
```

This passes when Claude invoked that skill at least once during the run, including by its namespaced `plugin-name:skill-name` form.

[Grader types](#grader-types) lists the other checks available, such as matching a regex or confirming a file was created.

With both files saved, run the case the way the [quickstart](#create-your-first-eval-suite) does, with `claude plugin eval .` from the plugin root.

### Set run limits and tools in prompt.md

Set a case's `max_turns`, `timeout_seconds`, `model`, `tags`, and `allowed_tools` in `prompt.md` frontmatter. For the other fields and the defaults, see the [prompt.md frontmatter](#prompt-md-fields) reference.

Claude receives the body exactly as you wrote it. `@path` mentions in it aren't expanded into file attachments, so if Claude needs to read a file, grant a tool for it in `allowed_tools`.

### Choose and weight graders

A grader's frontmatter sets its `type`, and optionally a `weight` that makes it count for more of the run's score and an [`arm`](#compare-against-a-no-plugin-baseline) that controls how it's scored against the baseline. Of the six types, `regex`, `tool_used`, `tool_order`, and `file_exists` are computed from the transcript and files and cost nothing, while `llm` and `baseline` call a judge model and add to the run's cost.

There are no custom-code graders.

[Grader types](#grader-types) lists each type's options and pass condition, and [what a grader can look at](#what-a-grader-can-look-at) lists the values `target` and `focus` accept.

By default, the judge for `llm` and `baseline` graders is the model Claude Code uses for background tasks. Pass `--judge-model sonnet` or a full model ID to choose the judge yourself.

#### Choose graders that give a stable signal

An `llm` grader asks a model for a verdict, so its answer can differ between runs, and it differs more the longer the text it has to read. These habits keep a suite's scores steady enough to trust:

* For long output such as a generated file, grade it with a `regex` grader over the file's contents, which checks the whole file the same way every time. Keep `llm` graders for short outputs, with rubrics written as concrete PASS and FAIL conditions.
* Give each case one grader on the result, such as the final message or a produced file, and one on the steps Claude took to produce it, such as `tool_used` or `tool_order`. Together they tell you both whether the answer was right and whether your plugin produced it.
* If a case's `tool_used: Skill` grader passes but `Δ` is negative, suspect the judge before the plugin. A small judge model can mark a correct answer wrong because it's formatted differently from what the rubric describes. Re-run with `--judge-model sonnet`, and tighten the rubric so formatting doesn't decide the verdict.
* To check that a build or test passed inside the run, have the prompt ask Claude to run it and write the outcome to a file, grade that file, and assert the command ran with a `tool_used` grader whose `input_match` names the command.

### Score against the no-plugin baseline

When a plugin is under test, a case normally runs in two arms. The with-arm is its runs with the plugin loaded, and the without-arm is the same number of runs without it. The summary and report show both scores and `Δ`, the with-arm score minus the without-arm score.

In these situations a case runs the with-arm only, so it gets no `W/OUT` score or `Δ`:

* **You pass `--ablation none`**: every case runs one arm, which halves the cost when you don't need the comparison, such as while iterating on graders.
* **The case resumes a transcript and the target is a path**: with a [target](#choose-what-to-evaluate) such as `.` rather than an installed plugin's name, a [`context.history_file`](#add-setup-or-history-with-case-yaml) case runs one arm by default, on the assumption that the recorded conversation already reflects the plugin. The run prints a `single-arm (no Δ)` notice on stderr naming these cases. To compare the resumed turn with and without the plugin, pass `--ablation with-without`.
* **No plugin was found for the case**: when the target is a path, a case whose plugin Claude Code couldn't locate also runs one arm by default. See [the baseline arm shows no plugin](#the-baseline-arm-shows-no-plugin-or-delta-is-zero) to fix it.

In a two-arm run, some graders are reported with `scored: false`. A check like "the skill was invoked" can never pass without the plugin, so counting it would push the without-arm toward zero and inflate `Δ`. To keep the two arms comparable, Claude Code excludes such graders from the score in both arms and reports them in the with-arm as pass/fail indicators only. That includes:

* Every `tool_used` grader whose `tool` is `Skill`
* Every `regex` grader with `target: mock_calls` and every `llm` grader with `focus: mock_calls`, when each [mocked server](#mock-mcp-servers) in the case is one your plugin declares
* Any grader you mark `arm: with-only`

Three settings change that exclusion:

* **Every grader excluded**: if every grader in a case is in the excluded set, they're scored normally instead, since there would be nothing left to score.
* **`arm: both`**: set `arm: both` on a grader to score it in both arms, which is what you want for a "must not invoke the skill" check with `min: 0` and `max: 0`.
* **`--ablation none`**: under `--ablation none` nothing is excluded, so the same suite can produce a different absolute score in the two modes.

### Use a different eval directory

If `evals/` is already taken by another tool, keep the suite in a different directory. You can record that directory in the plugin's `plugin.json` so every run and every collaborator uses it, or pass it on the command line for a single run:

* **In `plugin.json`**: add `"experimental": { "evals": "quality/evals" }`.
* **On the command line**: pass `--eval-dir quality/evals` to both `claude plugin eval` and `claude plugin eval init`.

If you set both, the flag's directory is used. Give a relative path of plain directory names such as `qa` or `quality/evals`. An absolute path or one containing `..` isn't accepted: as a flag value it's an error, while an unusable manifest value prints a `Warning:` line and the run uses `evals/` instead. Cases, results, and `init` output all move to that directory.

## Set up fixtures and mocks

A case can need more than a prompt: files or a git repository in the workspace, an earlier conversation to continue, or answers from the MCP servers your plugin connects to. Each of those is set up beside the case so runs stay repeatable.

### Seed the workspace or conversation

Each run starts in an empty workspace. When a case needs more than the prompt, add a `case.yaml` beside `prompt.md` with a `context` block:

* **Fixture files or a git repository**: write a Bash script in the case directory and name it in `context.scaffold_script`. The script runs as you, outside the agent's sandbox, and only when you pass `--scaffold`, so pass that flag only for suites you or your organization wrote.
* **An earlier conversation to continue**: save the transcript as a `.jsonl` file and name it in `context.history_file`, and the case's prompt becomes the next user turn. When the target is a path, such a case runs [without a baseline arm](#compare-against-a-no-plugin-baseline) by default.
* **Fixture directories Claude can read during the run**: list them in `context.add_dirs`.

A `case.yaml` also needs `schema_version: "1.1"` and `name`; the [case.yaml fields](#case-yaml-fields) reference has the full list.

This `case.yaml` seeds a workspace from a script and lets Claude read fixtures from a `resources/` directory:

```yaml theme={null}
schema_version: "1.1"
name: changelog-from-diff
tags: [smoke]
context:
  scaffold_script: fixture.sh
  add_dirs: [resources]
```

A scaffold script starts in the empty workspace with a small fixed environment: your shell's `PATH`, `HOME` set to the run's temporary home directory, `TMPDIR`, and a few constants such as `TERM=dumb`. Nothing else from your shell reaches it, and neither do the case's `EVAL_*` variables. If the script exits non-zero or runs longer than 120 seconds, that run scores 0 with a `scaffold failed` error. Use the script for files and git state only, since project configuration it writes [isn't loaded](#how-runs-are-isolated).

### Mock MCP servers

You can evaluate a plugin whose skills call MCP tools without the real service behind them. Put one Markdown file per tool under `evals/mocks/<server>/<tool>.md` for the whole suite, or under a case's own `mocks/` directory for one case, where `<server>` is the server's name in your plugin's [MCP configuration](/docs/en/plugins/components#mcp-servers).

By default, Claude Code registers substitute servers under your plugin's server names. On a substitute, tools with a mock file answer from it and are allowed without an `--allow-tools` grant, and a tool with no mock file isn't available to Claude. A substitute with no mocks appears in the case's `mocked:` progress line as `plugin_<plugin>_<server>[not started: no mock]`. Substitutes don't sandbox the plugin, which [runs as you](#security).

The file's body is what the tool returns to Claude. This mock substitutes for a `create_issue` tool on a server named `tracker`, checks the input Claude sends, and echoes the title back. Save it as `evals/mocks/tracker/create_issue.md`:

```markdown theme={null}
---
expect:
  title: string
  priority: [low, medium, high]
---

Created issue #4821: {{input.title}}
```

A mock file's body and frontmatter accept these options:

* **Substitutions**: insert fields from the call's input with `{{input.<field>}}`, and the contents of a fixture file beside the mock with `{{file:fixtures/{input.<field>}.json}}`.
* **`expect:`**: the `expect:` block guards the input. If a call violates it, the run aborts with score 0 and records why, so a case can assert what your plugin asked the server to do.
* **`error: true`**: set `error: true` to return the body as a tool error instead.
* **`type: agent`**: set `type: agent` to have the judge model answer as the server from instructions in the body. Calls to agent mocks share one [budget per run](#mock-call-budget-exceeded) of four times the case's `max_turns`, and a call past it aborts the run with score 0.

The [mock file reference](#mock-files) lists every key and the `_server.md` and `_tools.json` files.

To grade the calls themselves, point a grader at `target: mock_calls`.

To run against the plugin's real MCP servers instead, pass one of these flags. Either way those processes run as you, outside the run's sandbox, and their tools need an [`--allow-tools` grant](#grant-tools):

* **`--allow-real-servers`**: start the real process for each server you haven't mocked, and keep answering mocked tools from their files
* **`--mocks off`**: ignore `mocks/` entirely and start every server the plugin declares

#### Replay agent mock answers

A `type: agent` mock answers with a call to the [`--judge-model`](#command-options), so its output varies between runs and changes if you change the judge. When a run completes without an error or abort, Claude Code saves each answer an agent mock gave under the results directory in `mock-recordings/`.

Open `ADOPT.txt` there to see each recording and the `.replay/<server>/` directory to copy it into, beside the mock that produced it. After you copy a recording there, later runs answer the identical call from it with no model call. Commit `mocks/.replay/` with the rest of `mocks/` so CI runs are repeatable.

## Run evals

Once a suite exists, `claude plugin eval` runs it. You choose which plugin and cases run with the target argument, grant any tools the cases need beyond the read-only set with `--allow-tools`, and control run count, models, cost, and output with the other options.

### Choose what to evaluate

Most of the time you run `claude plugin eval .` from the plugin root, which runs every case in the suite with the plugin you're standing in loaded. To run a single case file, or to evaluate a plugin you installed rather than one you're developing, pass a different target:

| Target | What runs |
| :- | :- |
| A plugin's root directory, such as `.` | Every case under its eval directory, with that plugin loaded |
| A single `prompt.md` or `case.yaml` file | That case, with its enclosing plugin loaded |
| An installed plugin by name, `name` or `name@marketplace` | The plugin and the cases in its eval directory, read [in place or from the installed copy](/docs/en/plugins/loading#in-place-and-copied-plugins). Results are written under `./evals/results/` in your current directory, or `./<dir>/results/` with `--eval-dir` |
| `name@skills-dir` | The same, for a [skills-directory plugin](/docs/en/plugins/loading#plugins-shared-through-a-repository) |
| `name@inline` | Every case of a plugin folder that you load with [`--plugin-dir`](/docs/en/cli-reference#cli-flags). Use the name in the plugin's `plugin.json`, as in `claude --plugin-dir ./src plugin eval my-plugin@inline`. Requires Claude Code v2.1.349 or later |
| Omitted | The current directory as a path |

Add `--case <glob>` to filter by case name and `--tag <tag>` to keep cases with any of the given tags.

Put the target before `--tag`, `--allow-tools`, `--disallow-tools`, and `--json`. The first three take a list and `--json` takes an optional path, so each of them reads a target that follows as its own value.

### Grant tools

To let cases use `Bash`, `Write`, `Edit`, `WebFetch`, or `WebSearch`, grant them with `--allow-tools`, which applies to every case in the run.

This example grants `Write`, `Edit`, and shell commands that start with `npm test`:

```bash theme={null}
claude plugin eval . --allow-tools Write Edit "Bash(npm test *)"
```

Runs don't stop to ask for permission. If a built-in tool needs a grant you didn't give, Claude Code removes it from the session. When a case asked for a tool you didn't grant, the progress output lists it as `not granted`.

Claude Code pre-approves these tools without a grant:

* The read-only tools the case lists in its `allowed_tools` field, from `Read`, `Glob`, `Grep`, `Skill`, `Agent`, `TodoWrite`, and the task tools `TaskCreate`, `TaskGet`, `TaskList`, `TaskUpdate`, and `TaskStop`
* [Mocked](#mock-mcp-servers) MCP tools

To let Claude call your plugin's real MCP servers, do both of these:

* Pass `--allow-real-servers` to start the servers that have no mock files, or `--mocks off` to start all of them.
* Grant their tools by name, in the form `mcp__plugin_<plugin>_<server>__<tool>`, such as `--allow-tools "mcp__plugin_my-plugin_github__*"`.

A [mod](/docs/en/plugins/mods/overview) in the plugin can [allow a call that goes beyond a grant](#plugin-hook-approvals), unless Claude Code's [built-in guard](/docs/en/plugins/mods/admin#know-what-happens-by-default) blocks it.

#### Pre-approve reads from another path

To pre-approve reads under a folder such as `/data`, grant a [`Read` rule](/docs/en/permissions#read-and-edit) with a leading `//`, as in `--allow-tools "Read(//data/**)"`. On native Windows, the same grant for `C:\data` is `Read(//c/data/**)`. Listing `Read`, `Glob`, or `Grep` alone doesn't pre-approve every path on your machine.

#### Shell grants need a sandbox

When you grant `Bash` in any form, every command runs under Claude Code's [OS-level sandbox](/docs/en/sandboxing). Writes are confined to the run's workspace, your home directory and Claude Code configuration are unreadable, and network access is limited to domains you grant with `--allow-tools "WebFetch(domain:example.com)"`. If you grant Bash or PowerShell on a machine with no sandbox backend, Claude Code refuses each run rather than running it unconfined, and the case shows a run error and usually scores 0. Native Windows has no backend, so run shell-granting suites under WSL2; on Linux, install `bubblewrap` and `socat` first. See the [sandboxing prerequisites](/docs/en/sandboxing).

#### Shell grants refused on a managed machine

When shell-granting runs are refused on a machine your organization manages, a `sandbox` key in its [managed settings](/docs/en/managed-settings) can be the cause. The error begins `A shell tool (Bash or PowerShell) was granted but this machine cannot confine it (no sandbox backend on this platform, or it is not installed)`.

When a managed key is the cause, the message ends with `this machine's managed settings:` and the key, which the per-run progress line cuts off:

* **Without `--json`**: read it from the summary table's `NOTES` column, as in `sandbox.enabled is false`
* **Under `--json`**: read it from the [JSON result](#json-result), in the run's `error` field

Ask your administrator whether that setting can change for your machine, or drop the shell grant from that run.

### Remove a built-in tool from runs

To remove a built-in tool from every case, pass its [exact name](/docs/en/tools-reference) to `--disallow-tools`. For one case, list the name in that case's [`disallowed_tools`](#prompt-md-fields) field. Requires Claude Code v2.1.299 or later.

If you only omit `Agent` from `allowed_tools`, Claude can still call it.

To remove `Agent` and `TaskStop` from every case, run this in your shell:

```bash theme={null}
claude plugin eval . --disallow-tools Agent TaskStop
```

The output lists both tools after `Removed from Claude's tools in every case`.

### Command options

This table covers the options for run count, models, scoring, cost, tool grants, mocks, and output. Run `claude plugin eval --help` for the complete list, which also includes `--case`, `--tag`, `--eval-dir`, `--no-scaffold`, `--report`, and `--verbose`.

| Option | Default | Effect |
| :- | :- | :- |
| `--runs <n>` | Each case's `runs`, else 3 | Runs per case per arm |
| `-j`, `--concurrency <n>` | `1` | Run up to this many agent runs at once, from 1 to 8. They share your account's rate limit, so this shortens wall-clock time rather than raising throughput past that limit. Results keep case order |
| `--model <model>` | Each case's `model`, else `ANTHROPIC_MODEL` if set, else Claude Code's default | Model for the agent under test. Pin it in CI so a model rollout isn't mistaken for a plugin regression |
| `--judge-model <model>` | The model for [background tasks](#grade-the-result) | Model for `llm` and `baseline` graders |
| `--ablation <mode>` | Decided per case; see [Score against the no-plugin baseline](#compare-against-a-no-plugin-baseline) | Whether to also run each case without the plugin to measure what it adds. `none` runs one arm; `with-without` adds the no-plugin baseline |
| `--threshold <0..1>` | `1.0` | A case passes when its with-arm score is at least this. Any case below it makes the command exit 1 |
| `--max-cost-usd <usd>` | No ceiling | A ceiling on the run's list-price cost estimate, not on plan usage. Checked before each run starts. Once spent, nothing further starts; runs that already started finish, so spend can pass the ceiling by those runs. If any run is left unstarted, the command exits 2 with partial results |
| `--allow-tools <tools...>` | None | Grant tools beyond the read-only set. See [Grant tools](#grant-tools) |
| `--disallow-tools <tools...>` | None | Remove built-in tools from every case. See [Remove a built-in tool from runs](#disallow-tools) |
| `--scaffold` | Off | Run each case's [`scaffold_script`](#add-setup-or-history-with-case-yaml) |
| `--trust-plugin` | Off | Skip the first-run trust prompt for a plugin whose code and suite you'd run yourself. Pass it in CI so the job is never refused by or left waiting at the prompt. See [What a run can access](#security) |
| `--mocks <mode>` | `record` | `record` answers MCP tool calls from [mocks](#mock-mcp-servers) and saves agent-mock answers for replay. `off` ignores mocks and starts the plugin's real MCP servers |
| `--allow-real-servers` | Off | With `--mocks record`, also start the plugin's real MCP servers for servers that have no mock |
| `--json [path]` | Off | Print the [result document](#json-result) to stdout, or write it to a path ending in `.json`. The run is quiet: no progress lines or summary table |
| `--output-dir <dir>` | `<eval dir>/results/<timestamp>/` | Where `aggregate-result.json` and `report.html` go |
| `--no-publish` | | Keep the HTML report local. See [HTML report](#html-report) |
| `--publish-report` | | Publish the report even where it would stay local by default, such as a run a Claude Code session started |
| `--keep-temp` | Off | Keep every run's sandbox directory and print its path, for debugging what Claude produced |

### Run evals in CI

In your CI job, run the suite with `--json` to write the result for archiving, and fail the build on the exit code. Pass `--trust-plugin` so the job never waits at the [first-run trust prompt](#security), pin both models so scores are comparable over time, keep the report local, and set a cost ceiling as an upper limit:

```bash theme={null}
claude plugin eval . \
  --trust-plugin \
  --json results.json \
  --threshold 0.8 \
  --model claude-sonnet-5 \
  --judge-model claude-haiku-4-5 \
  --no-publish \
  --max-cost-usd 20
```

The job's exit code tells you what happened:

| Exit code | Meaning |
| :- | :- |
| 0 | The suite passed: every case scored at or above `--threshold` and nothing else failed the run |
| 1 | The suite failed. For example, a case scored below the threshold, a case file failed to load, or a run failed to start or [ended on an API error](#runs-ended-on-an-api-error). Other causes include no cases found, no way to ask you to trust the plugin directory, an invalid option, and a failed `--json` write |
| 2 | Partial run: the `--max-cost-usd` ceiling was hit, or your credential was rejected before or at the first run. `results.json` is still written with `partial: true` and the reason |
| 130 | Interrupted. Partial results are written |
| 143 | Terminated, such as by a CI timeout |

The with-minus-without delta is reported but never changes the exit code, and neither do problems writing or publishing the HTML report.

To see why a case scored low, run it locally without `--json` so the per-run progress and grader lines print.

A CI runner also needs these in place:

* **Install and credentials**: a CI runner needs a Claude Code install and [credentials in the environment](/docs/en/authentication) such as `ANTHROPIC_API_KEY` or your cloud provider's variables.
* **Trust**: without `--trust-plugin`, a job whose checkout directory Claude Code doesn't already trust needs the [first-run trust prompt](#trust-the-plugin-directory), and a run that can't ask is refused with exit 1.
* **`init` in CI**: `claude plugin eval init` needs a terminal to ask you its questions; in CI, run `claude plugin eval init --bare <name>` to get the blank template.

To keep costs predictable, give quick every-change suites only graders that don't call a judge, use `--ablation none` where you don't need `Δ`, and leave `partial: true` documents and runs with `skippedPaidGraders` out of any trend you chart.

## Read the results

Every run with at least one case writes a `results/<timestamp>/` directory inside the eval directory, containing `aggregate-result.json` and `report.html`. For a path target that's under the plugin; for a plugin you named, it's under your current directory, as the [target table](#choose-what-to-evaluate) shows. The summary table, the JSON, and the report all render the same result data.

### HTML report

`report.html` is a single self-contained file that makes no external requests, so you can attach it to a CI job or open it from disk. This example is the top of a report for a three-case suite run with `--threshold 0.8`; the cost shown is a list-price estimate and varies with the model and the number of cases:

![Top of an eval report: a verdict line reading "Plugin effect: +33.3 pts vs baseline, improved 2, flat 1, regressed 0 of 3 cases", five summary tiles for suite score, ablation delta, baseline score, cases passing the threshold, and perfect runs, then the first case with its delta, score bar, and one run whose two graders both show pass](https://mintcdn.com/claude-code/qq7LHDi_F0aeFHgk/images/plugin-eval-report.png?fit=max\&auto=format\&n=qq7LHDi_F0aeFHgk\&q=85\&s=106eb6e6a70a6565f891ea3a4564f87d)

Read it from the top down:

* **The verdict line and tiles** answer whether the plugin helped across the whole suite. Suite score is the mean of the per-case with-plugin scores, Ablation Δ is how far that is above or below the baseline score, and Cases counts how many met the threshold. Perfect runs is the share of with-plugin runs where every grader passed.
* **Each case card** shows the case's own `Δ` and with-plugin score, with a tick on the bar at the threshold. A case whose `Δ` is negative gets a red left edge, so regressions stand out when you scroll.
* **Inside a case**, the with-plugin runs come first and the baseline runs after. Each run lists its graders with a pass or fail chip. A failed grader is already expanded with its explanation, and an `llm` grader also shows the judge's votes and the evidence it was shown, which is where you find out why a run scored low. Graders that don't count toward the score, such as `tool_used: Skill`, carry a `plugin-fired indicator` badge.
* **Prompt and Graders**, below the runs, show the case's prompt and each grader's rubric or pattern, so someone reading the report without the suite can see what was asked and what counted as good.

If you're signed in with a claude.ai subscription and [artifacts](/docs/en/artifacts) are available for your account, Claude Code also publishes the report as a private artifact and prints `Published: <url>`. Pass `--no-publish` to keep it local. If no `Published:` line appears, such as with API-key authentication, the local file is the report.

A run that a Claude Code session started, such as when you ask Claude to run the suite for you, also stays local, and its `Report:` line says `kept local`. Add `--publish-report` to that command to publish it.

### JSON result

To check results from a CI script, parse `aggregate-result.json` or the `--json` output. Both are the same document, with `schemaVersion: 1`. Later Claude Code versions can add fields, so write your script to ignore any it doesn't recognize.

These are the fields a gating script usually reads. The document also carries the suite configuration, every grader definition, and per-run grader results with explanations and evidence:

| Field | Meaning |
| :- | :- |
| `partial`, `partialReason` | `true` with `cost_ceiling`, `interrupted`, or `auth_failed` when the suite didn't finish. Leave partial results out of trend charts |
| `aggregates.overallScore` | Mean case score across the suite |
| `aggregates.casesPassed`, `aggregates.casesTotal` | Cases at or above `--threshold`, and the total |
| `aggregates.meanDelta` | Mean `Δ` across cases, under the two-arm mode |
| `cases[].name` | Case name |
| `cases[].aggregates.score` | Mean with-arm run score for the case |
| `cases[].aggregates.delta` | With-arm score minus without-arm score. Omitted when the case ran one arm or the arms aren't comparable |
| `cases[].arms.with[].error` | `null`, or why a run ended abnormally, such as `timed out after 300s`. Some of these runs are still graded on what they produced. A run that [ended on an API error](#runs-ended-on-an-api-error) scores 0 without grading |
| `cases[].arms.with[].aborted` | Present when a [mock](#mock-mcp-servers) stopped the run through `expect:`, `abort_when`, or the [agent-mock call budget](#mock-call-budget-exceeded), with `server`, `tool`, and `reason`. The run scores 0 and `error` stays `null` |
| `cases[].arms.with[].pluginHookApprovals` | Requires Claude Code v2.1.327 or later. Present when the run recorded calls that a [mod](/docs/en/plugins/mods/overview) in the plugin allowed [beyond the run's own permission check](#plugin-hook-approvals). The `approved` field names the tool for each of those calls that ran, and the `refused` field for each one the run recorded as refused |
| `cases[].arms.with[].skippedPaidGraders` | `true` when the cost ceiling skipped this run's judge graders, so its score isn't comparable |
| `costUsd`, `durationSeconds`, `claudeVersion` | Estimated cost at list price including judge calls, wall-clock seconds, and the Claude Code version that ran the suite |

## What a run can access

`claude plugin eval` loads the target plugin's skills, hooks, and agents and runs its eval suite on your machine, as you. Pointing it at a plugin is the same trust decision as `claude --plugin-dir`, so only evaluate plugins you trust.

The isolation described in this section limits what the agent under test can reach; it isn't a boundary against the plugin's own code, and a suite that passes says nothing about whether the plugin is safe.

### Trust the plugin directory

When you run `claude plugin eval` against a directory you haven't trusted yet, Claude Code asks `Trust this plugin directory?` before it loads anything from it. If you answer yes inside a git repository, you trust the whole repository, for interactive sessions too.

Claude Code skips the trust prompt in these cases:

* You already trusted the directory, at this prompt or in an interactive `claude` session
* You pass the name of an installed plugin or a skills-directory plugin as the [target](#choose-what-to-evaluate)
* You pass `--trust-plugin`, which is only for a plugin you'd run on your own machine

Otherwise, when stdin or stdout isn't a terminal, or under `--json`, Claude Code can't ask and the command exits 1.

If someone else wrote any part of the plugin, or you start its [real MCP servers](#mock-mcp-servers), treat its scores as advisory. Hooks and servers run outside the agent's sandbox and could modify the files the graders read.

### Opt in to scaffold scripts and extra tools

Some parts of the plugin and suite run only when you pass their flag for that run:

* A case's [`scaffold_script`](#add-setup-or-history-with-case-yaml) with `--scaffold`
* [Tools beyond the read-only set](#grant-tools) with `--allow-tools`

A case's `allowed_tools` field and a skill's own `allowed-tools` frontmatter can't widen either one. A [mod](/docs/en/plugins/mods/overview) in the plugin can still [allow a call that goes beyond a grant](#plugin-hook-approvals), unless Claude Code's [built-in guard](/docs/en/plugins/mods/admin#know-what-happens-by-default) blocks it.

### How runs are isolated

Each run gets a temporary home directory, working directory, and Claude Code configuration, and the agent under test runs there as a `claude -p` child process with your plugin loaded. Keep these consequences in mind when you write cases:

* **Personal and project Claude Code configuration files don't load.** Ship any skills, agents, hooks, or MCP servers a case depends on in the plugin under test, since a [`scaffold_script`](#add-setup-or-history-with-case-yaml) can supply only files and git state.
  * **Personal**: your user settings file, hooks, `CLAUDE.md` files, MCP servers, other installed plugins, memory, and skills are absent.
  * **Project**: no `.claude/` directory, `CLAUDE.md`, or `.mcp.json` loads from above the workspace or inside it, even one a `scaffold_script` wrote. Directories in `add_dirs` grant read access only.
* **Most of your shell environment is withheld.** Only an [allowlist](#prompt-md-fields) and `EVAL_*` variables reach the run.
* **Managed policy can still restrict a run.** Restrictions in [managed settings](/docs/en/managed-settings) an administrator deployed to the machine apply inside a run, so results on a managed machine can differ from an unmanaged one by that policy.
* **The Artifact tool is off.** A skill that publishes an [artifact](/docs/en/artifacts) can be graded only on what it produces before that step.
* **The case definitions are hidden from the agent.** A run can't read the eval directory, so Claude can't see the case's prompt, its graders, or sibling cases.
* **No network sandbox outside shell commands.** Shell commands you grant run under the sandbox's network rules. A `WebFetch(domain:…)` grant reaches that domain directly, and the plugin's own hooks and real MCP servers can reach any host.

## Eval suite reference

Everything an eval suite can contain lives under the plugin's eval directory, `evals/` unless you [configured another](#use-a-different-eval-directory). A directory counts as a case when it holds a `prompt.md` or a `case.yaml`, and a case without at least one grader fails to load with an `invalid case.yaml` error that names `graders`. This tree shows every file `claude plugin eval` reads or writes in the eval directory:

```text theme={null}
evals/
├── <case>/                        # one directory per case; nest under a non-case directory to group
│   ├── prompt.md                  # frontmatter: case and run fields; body: the prompt
│   ├── case.yaml                  # optional: context.* fields, or the whole case in one file
│   ├── graders/
│   │   └── <name>.md              # one grader per file; frontmatter: type and options; body: rubric
│   ├── mocks/                     # optional: mocks for this case only, same layout as below
│   └── <fixtures, scripts, transcripts referenced by case.yaml>
├── mocks/                         # optional: suite-wide MCP mocks
│   ├── <server>/
│   │   ├── <tool>.md              # one mocked tool; body: the tool result
│   │   ├── _server.md             # optional: one agent that answers several tools
│   │   ├── _tools.json            # optional: saved tools/list response for real descriptions and schemas
│   │   └── fixtures/              # files inserted with {{file:fixtures/...}}
│   └── .replay/<server>/          # adopted agent-mock recordings, answered without a model call
└── results/<timestamp>/           # written by each run; add results/ to .gitignore
    ├── aggregate-result.json
    ├── report.html
    └── mock-recordings/           # agent-mock answers from clean runs, with ADOPT.txt
```

### prompt.md frontmatter

`prompt.md` frontmatter accepts these fields. An unknown key is an error:

| Field | Default | Purpose |
| :- | :- | :- |
| `schema_version` | `"1.1"`, set for you | Case format version. Cases written as `prompt.md` get it automatically, so you rarely set it |
| `name` | The directory name | Case name. `--case` globs match it and the report keys on it |
| `description` | | For humans. Not used at run time |
| `tags` | `[]` | Labels for `--tag` filtering. A case runs if any of its tags matches |
| `plugins` | The nearest enclosing plugin | Plugin directories under test, relative to the case directory. Set `plugins: ["../.."]` when auto-detection doesn't find your plugin; see [the plugin didn't load](#the-baseline-arm-shows-no-plugin-or-delta-is-zero) |
| `runs` | `3` | Runs per arm, 1 to 50. `--runs` overrides it |
| `expected_outcome` | | For humans. Not used at run time |
| `model` | The child session's default | Model for the agent under test. `--model` overrides it |
| `max_turns` | `10` | Turn cap, up to 200. Hitting it is recorded as a run error and usually lowers the score, so set it generously |
| `timeout_seconds` | `300` | Wall-clock cap per run, up to 3600 |
| `allowed_tools` | `[]` | Tools the case wants, such as `[Read, Glob, Grep, Skill]`. See [Grant tools](#grant-tools) |
| `disallowed_tools` | | Exact built-in tool names to [remove from this case](#disallow-tools), such as `[Agent, TaskStop]` |
| `append_system_prompt` | | Text appended to the child session's system prompt |
| `env` | `{}` | Extra environment variables for the child session. Keys must match `EVAL_[A-Z0-9_]*`; any other key fails the run. The run inherits only an allowlist from your shell: basics such as `PATH` and locale, proxy and certificate settings, the variables that select and authenticate your model provider, most `ANTHROPIC_*` and `CLAUDE_CODE_*` configuration, and `EVAL_*`. To pass the plugin anything else, such as a toolchain setting, export it as an `EVAL_*` variable |

### case.yaml fields

`case.yaml` is an alternative or companion to `prompt.md`: it describes a case in YAML and adds the fields that point at other files. It requires `schema_version: "1.1"` and `name`. The `prompt.md` fields `description`, `tags`, `plugins`, `runs`, and `expected_outcome` go at the top level; `model`, `max_turns`, `timeout_seconds`, `allowed_tools`, `disallowed_tools`, `append_system_prompt`, and `env` go under `execution:`.

When both files exist, `prompt.md` frontmatter overrides the matching `case.yaml` fields other than `disallowed_tools`, where the two lists combine. The `prompt.md` body is the prompt, and `graders/*.md` are added after any graders listed in `case.yaml`.

These fields exist only in `case.yaml`:

| Field | Purpose |
| :- | :- |
| `context.scaffold_script` | A Bash script in the case directory that runs in the empty workspace before Claude starts, to create fixture files or a git repository. It runs only when you pass [`--scaffold`](#add-setup-or-history-with-case-yaml), with a minimal environment and a 120-second limit, and a non-zero exit fails the run |
| `context.history_file` | A `.jsonl` transcript in the case directory to resume. The case's prompt becomes the next user turn |
| `context.add_dirs` | Directories inside the case directory that Claude may read during the run, granted read-only |
| `execution.prompt` | The prompt, when you keep the whole case in `case.yaml` and omit `prompt.md` |
| `graders` | A list of graders, each with a `name` plus the same keys a `graders/*.md` file takes in frontmatter. For `llm` graders, put the rubric in `criteria` |

### Grader frontmatter

Every grader file under `graders/` takes these keys in frontmatter, plus the options for its type. The grader's name is the filename without `.md`:

| Key | Default | Purpose |
| :- | :- | :- |
| `type` | required | One of the [grader types](#grader-types) |
| `weight` | `1` | Relative weight in the run's score. Any positive number |
| `arm` | unset | `with-only` excludes the grader from scoring in a [two-arm run](#compare-against-a-no-plugin-baseline); `both` forces a grader Claude Code would otherwise exclude to be scored in both arms |

#### What a grader can look at

`regex` graders take a `target` and `llm` graders take a `focus`. Both accept the same values:

| Value | What the grader sees |
| :- | :- |
| `last_message` | Claude's final response text. This is the default |
| `trace` | The session as JSON, one message per line. A `regex` grader sees every message; an `llm` judge sees the first 12 and the last 12. Quotes and newlines inside it are JSON-escaped, so a regex matches `\"` rather than `"` |
| `files` | The list of paths Claude created during the run, one per line. Not their contents, and not files that a scaffold created or that Claude only modified |
| `{ source: file, path: <path> }` | The contents of one file in the workspace after the run. Use this to grade what the plugin produced. A PNG, JPEG, GIF, or WebP file is shown to an `llm` judge as an image. An `llm` judge refuses other binary files such as `.pptx` or PDF; render them to an image or write them out as text and grade that |
| `mock_calls` | Each call Claude made to a [mocked MCP tool](#mock-mcp-servers), with its input and the mock's answer |

#### Grader types

Each grader type below lists its options and when it passes:

| Type | Options | Passes when |
| :- | :- | :- |
| `regex` | `pattern`, `flags`, `match`, `target` | The JavaScript regex `pattern` is found in the target. Set `match: not_contains` to require absence or `match: "count:N"` to require exactly N matches. Put case-insensitivity in `flags: i`; inline `(?i)` isn't supported |
| `tool_used` | `tool`, `input_match`, `min`, `max` | The number of calls to `tool` whose JSON-encoded input matches the optional `input_match` regex is between `min`, default 1, and `max`, default unlimited. To assert a tool was never called, set both `min: 0` and `max: 0` |
| `tool_order` | `before`, `after` | Both tools were called and the first matching `before` call precedes the first matching `after` call. Each is a tool name or `{ tool, input_match }` |
| `file_exists` | `path`, `exists` | A file that Claude created matches the `path` glob, or none does with `exists: false`. Only files created during the run count |
| `llm` | `criteria`, `focus` | A judge model votes PASS on the rubric in at least two of three votes. In the `.md` layout the file body is the criteria |
| `baseline` | `baseline_file`, `criteria` | A judge finds the run satisfies the criteria at least as well as the reference transcript at `baseline_file`, a `.jsonl` in the case directory |

### Mock files

A `<tool>.md` file under `mocks/<server>/` answers one tool. Its body is the tool result, with `{{input.<field>}}` and `{{file:fixtures/<name>}}` substitutions. Its frontmatter accepts these keys:

| Key | Default | Purpose |
| :- | :- | :- |
| `type` | `fixed` | `fixed` returns the body as written. `agent` treats the body as instructions for the [judge model](#command-options), which acts as the server for the run and sees earlier calls as history |
| `expect` | unset | A map from dotted input paths to a type name such as `string`, `number`, `boolean`, `array`, or `object`, a [`/regex/`](#expect-patterns), a literal, or a list of allowed literals. A call that violates it aborts the run with score 0 and is reported as `aborted` with the server, tool, and reason |
| `error` | `false` | `fixed` only. Return the body as a tool error |
| `abort_when` | unset | `agent` only. Prose listing the only conditions under which the agent may abort the run |

Two optional files sit beside the tool files in a server's directory:

* **`_server.md`**: a single `type: agent` mock that answers several tools, listed in its `tools:` frontmatter key. A `<tool>.md` for the same tool takes precedence. An `expect:` guard here is a load error unless `tools:` lists a single tool, so put the guard on the individual `<tool>.md` instead
* **`_tools.json`**: a saved `tools/list` response from the real server, so mocked tools carry their real descriptions and input schemas instead of a permissive placeholder

A case's own `mocks/` directory uses the same layout and overrides the suite's mocks file by file.

#### Regex patterns in expect

A `/regex/` value in `expect:` uses a small dialect that Claude Code checks when it loads the suite:

* Literal characters, `.`, escapes such as `\d`, and character classes such as `[a-z]`
* The quantifiers `*`, `+`, `?`, and the `{m,n}` forms, each on a single character, escape, or class
* An optional `^` at the start and `$` at the end
* The flags `i` and `s` only

A pattern outside the dialect, such as one with a group, alternation, a backreference, lookaround, or another flag, stops the case from loading: the case scores 0 and its error names the pattern. To allow several exact values, write a list of literals instead of an alternation.

Each pattern checks values only up to a maximum length, and a longer value counts as a violation. Quantifiers can lower that length, and a leading `^` raises it, so anchor patterns with `^` and keep quantifiers few.

## Troubleshooting

These are the problems authors encounter most often, keyed on what you see.

### "plugin eval is currently in early access"

Your build predates general availability of the command. Run `claude update`, then run the command again in a fresh session.

### "plugin eval is currently unavailable"

Anthropic has switched the command off server-side. Nothing on your machine turns it back on; run `claude update` and try again in a fresh session later.

### "is not a trusted plugin directory, and this run cannot stop to ask you about it"

This is the first run against a directory Claude Code doesn't trust yet, and it can't ask you because stdin or stdout isn't a terminal or you passed `--json`. Run `claude plugin eval <dir>` once in a terminal and answer the prompt, or pass `--trust-plugin` if you trust the plugin's code and suite. See [What a run can access](#security).

### "is too old for claude plugin eval"

The `git` on your `PATH` is older than 2.31, so `claude plugin eval` stopped before running any case and exited 1 with a message naming your version:

```text theme={null}
git 2.30 is too old for claude plugin eval: it ignores the environment configuration (GIT_CONFIG_COUNT, added in git 2.31) that switches off the repository's git hooks and helper programs for the run. Install git 2.31 or newer.
```

For each run, Claude Code switches off git hooks, credential helpers, and other programs a repository's git configuration can start. It does so through environment configuration that git reads only from version 2.31. An older git ignores that configuration, so the suite stops rather than scoring runs where those programs could execute. Install git 2.31 or later and run the suite again.

Before v2.1.283, `claude plugin eval` didn't check the git version, and on an older git the suite ran with those programs left on.

### "cannot be evaluated where sessions load it"

You ran `claude plugin eval` in your shell with the name of a plugin installed from a marketplace you [added from a local path](/docs/en/plugins/loading#in-place-and-copied-plugins). No session could load the plugin from that marketplace now, so the command refuses with this message and exits with code 1.

```text theme={null}
Error: formatter@my-marketplace cannot be evaluated where sessions load it: no session could load it now. Its marketplace is a folder whose catalog could not be read, or lists it no more. Check the marketplace with `claude plugin marketplace list`, or pass ./<dir> to evaluate a directory.
```

The sentence after `no session could load it now.` names what failed.

Run `claude plugin marketplace list` in your shell and fix what the message names. For example, restore the marketplace directory or put the plugin's entry back in its catalog. To evaluate the plugin's source without the marketplace, pass its directory as the target, such as `claude plugin eval ./plugins/formatter`.

### "No eval cases found"

No `<case>/prompt.md` or `<case>/case.yaml` exists beneath the eval directory in effect, or your `--case` and `--tag` filters matched no case. Run from the plugin root, or run `claude plugin eval init` to create a suite.

### The baseline arm shows no plugin, or delta is zero

If the summary has no `W/OUT` column, or a case fails with "ablation requested but no plugin resolved", the usual cause is that no plugin was found for the case. If every case resumes a transcript through `context.history_file`, the missing column is expected instead, because those cases run [one arm by default](#compare-against-a-no-plugin-baseline). Otherwise, add `plugins: ["../.."]` to the case, giving the path from the case directory to the plugin directory.

If the plugin did load and `Δ` is still near zero with your `tool_used: Skill` grader failing, that's usually a real finding, meaning the skill's `description` doesn't trigger on the prompt's phrasing. Adjust the description and re-run the same suite.

### "Agent type '...' not found" for one of your plugin's agents

By default each case runs both with your plugin and without it, and the runs without it are the [no-plugin baseline](#the-no-plugin-baseline). When Claude dispatches one of your plugin's agents in a baseline run, the Agent tool call fails with `Agent type '<plugin>:<agent-name>' not found. Available agents: ...`. The list names only agents that exist without the plugin, such as the [built-in subagents](/docs/en/sub-agents#built-in-subagents).

The error is expected, since `Δ` compares your plugin's runs against the baseline. In the JSON result, the baseline runs are under `cases[].arms.without`.

> [!NOTE]
>
> In runs with your plugin loaded, Claude can dispatch one of your plugin's agents by its namespaced name, such as `my-plugin:code-reviewer` for the `code-reviewer` agent in a plugin named `my-plugin`. To skip the baseline runs, pass `--ablation none`.

### Everything scores zero although the right files were produced

Your graders target `files`, the list of created paths, when you meant the file's contents. Use `{ source: file, path: <path> }` as the `target` or `focus`.

Separately, `file_exists` counts only files created during the run, so a file the scaffold created or that Claude only edited is invisible to it; grade its contents, or use `tool_used` on `Edit`.

### A regex over the trace doesn't match text I can see

* **Wrong target**: the default `target` is `last_message`, not the trace.
* **JSON escaping**: when you do target `trace`, it's JSON per line, so quotes appear as `\"`.
* **Regex syntax**: regexes use JavaScript syntax, so put `i` in `flags` rather than writing `(?i)`.

### Tools are denied, MCP tools are missing, or Bash won't run

Built-in tools beyond the read-only set need your grant, such as `--allow-tools Bash Write`.

Your personal MCP servers don't load in a run. Runs use [mocks](#mock-mcp-servers) by default, so add a mock file for a plugin MCP tool that's missing. To use the plugin's real servers instead of mocks, follow [Grant tools](#grant-tools). Mocked cases fail on a machine with a [`managed-mcp.json`](/docs/en/managed-mcp#exclusive-control-with-managed-mcp-json) file, so run the suite on a machine without one.

If you granted Bash and the runs are still refused, read the full error, which the per-run progress line cuts short. It is in the summary table's `NOTES` column, or in the run's `error` field under `--json`. See [Shell grants refused on a managed machine](#shell-grants-refused-on-a-managed-machine) when the full error names a managed setting, or [Shell grants need a sandbox](#shell-grants-need-a-sandbox) when it doesn't.

### The run exits 1 but the results look fine

When every case scored at or above `--threshold` and the command still exits 1, a line on stderr names the cause, even under `--json`. For example, a case file failed to load, or runs [ended on an API error](#runs-ended-on-an-api-error). For the other causes, see the [exit codes](#run-evals-in-ci).

The default `--threshold` is 1.0, so the command exits 1 when any case scores below perfect. Set a threshold that matches the score you require.

### "a plugin's permission hook approved calls" or "tried to allow calls"

If you see a message that a plugin's permission hook approved calls or tried to allow calls, the hook is a [mod](/docs/en/plugins/mods/overview). The mod answered `allow` for tool calls that the run's own permission check didn't allow. To stop the mod from allowing those calls, fix its [`tool.check`](/docs/en/plugins/mods/events#approve-or-refuse-a-tool-call-before-the-user-is-asked) handler and run the suite again.

### `--json output path must end in .json`

You put the target after `--json`, so it was read as the output path. Put the target first, as in `claude plugin eval . --json`, or give `--json` an explicit `.json` path.

### A grader shows passed: false under a run that scored 1.0

That grader is excluded from the score by design in a two-arm run, and its `scored` field is `false`. See [Score against the no-plugin baseline](#compare-against-a-no-plugin-baseline).

### "ended on an API error and scored 0 without grading"

This stderr warning means the API answered at least one run's last request with an HTTP error, such as a rate limit or a plan usage limit. Such a run scores 0 with no grader results, and the command exits non-zero whatever the scores and `--threshold` are.

To fix it, find each affected run's error and resolve the cause it reports, then run the suite again:

* **Without `--json`**: the error is at the end of the run's progress line, after `error:`
* **Under `--json`**: the error is in the [JSON result](#json-result), at `cases[].arms.with[].error` or `cases[].arms.without[].error`

The count includes [baseline](#the-no-plugin-baseline) runs too. Their scores never decide whether a case passes, so every case can pass while the command still fails. In a two-arm run, the affected case's `W/OUT` and `Δ` print as `—`. For a usage or rate limit, see [Runs fail with a usage-limit or rate-limit error](#runs-fail-with-a-usage-limit-or-rate-limit-error-partway-through).

Before v2.1.299, such a run was graded on what it had produced.

### Runs fail with a usage-limit or rate-limit error partway through

Runs that end with a usage-limit or rate-limit error [score 0 without grading](#runs-ended-on-an-api-error), and the command exits non-zero. The suite still finishes and isn't marked `partial`. Re-run after the limit resets, with `--runs 1` or a `--case` filter if you need to stay under it.

### "mock call budget exceeded"

Every `type: agent` [mock](#mock-mcp-servers) in a run draws on one call budget of four times the case's `max_turns`, which is 40 calls at the default of 10. Calls answered from `.replay/` recordings count too, and the case's `mock budget` progress line prints the budget. A call past it aborts the run with score 0 and this reason, so raise `max_turns` in the case for a skill that makes many calls to agent mocks.

### Runs time out or hit the turn cap

The defaults are 10 turns and 300 seconds. Raise `max_turns` and `timeout_seconds` in the case for tasks that need more, and use `--max-cost-usd` as the cost ceiling rather than tight per-run limits.

## See also

* [Create a plugin](/docs/en/plugins/create): build the plugin you're testing, and load it with `--plugin-dir` during development
* [Plugin commands reference](/docs/en/plugins/cli-reference#plugin-eval): the `plugin eval` and `plugin eval init` command entries. The manifest's [`experimental.evals`](/docs/en/plugins/manifest-reference#fields) key is on the manifest reference
* [Skills](/docs/en/skills): how a skill's description decides when Claude invokes it, which is what a case that checks whether the skill triggers is measuring
* [Sandboxing](/docs/en/sandboxing): the OS-level sandbox that applies when you grant Bash to a run
* [Publish a plugin](/docs/en/plugins/publish): publish the plugin once its suite passes
* [Measure plugin cost and usage](/docs/en/plugins/measure): what the plugin adds to each session's context and where its usage shows up