# Require Bash sandboxing for your organization
Source: https://code.claude.com/docs/en/sandbox-admin-config

Require Bash sandboxing with managed settings, limit which settings developers can change, and test your policy.

You can require [Bash sandboxing](/docs/en/sandboxing) on your organization's computers through [managed settings](/docs/en/managed-settings). Bash sandboxing has the operating system limit where Claude's shell commands can write and which websites and servers they can reach. For one computer, see [Set up Bash sandboxing](/docs/en/sandbox-setup).

Under the [example policy](#enforce-sandboxing-with-managed-settings), Claude Code exits at startup on native Windows, and on Linux or WSL2 when the `bubblewrap` or `socat` package is missing. [Prepare your computers](#prepare-computers-for-sandboxing) before you deploy the policy.

## Prepare computers for sandboxing

Bash sandboxing runs on macOS with nothing to install. Linux and WSL2 computers need two packages, and Windows computers need a rollout choice.

### Prepare Linux and WSL2 computers

On Linux and WSL2, [install the `bubblewrap` and `socat` packages](/docs/en/sandbox-setup#set-up-linux-and-wsl2) that Bash sandboxing needs. If your policy sets the `sandbox.enabled` and [`sandbox.failIfUnavailable`](/docs/en/settings-reference#sandbox-failifunavailable) keys to `true`, Claude Code [exits at startup](/docs/en/sandbox-troubleshooting#sandbox-required-but-unavailable) on a computer that's missing either package. On Ubuntu, check whether you need an [AppArmor profile for bubblewrap](/docs/en/sandbox-troubleshooting#apparmor-restriction-stops-bubblewrap).

If you deploy your policy on Windows, set the [`wslInheritsWindowsSettings`](/docs/en/settings-reference#wslinheritswindowssettings) key to `true` so that Claude Code in WSL2 reads that policy. Set the key in the HKLM registry or the Windows managed settings file.

### Choose a rollout option for Windows computers

On Windows, Bash sandboxing runs only in WSL2. If your policy sets the `sandbox.enabled` and `sandbox.failIfUnavailable` keys to `true`, Claude Code exits at startup on native Windows. Before you deploy the policy, handle Windows computers in one of the following ways:

* **Move developers to WSL2**: have them [install Claude Code in WSL2](/docs/en/setup#install-in-wsl), then [prepare their WSL2 setup](#prepare-linux-and-windows-machines). If you use [server-managed settings](/docs/en/server-managed-settings), pick this option, because those settings reach native Windows computers too.
* **Skip Windows computers**: deliver the policy through MDM or a `managed-settings.json` file to macOS and Linux computers only

If you change the `failIfUnavailable` key to `false` or remove it, Claude Code starts on native Windows but can't sandbox commands:

* **Bash tool**: commands run unsandboxed
* **PowerShell tool**: if you also set the [`sandbox.allowUnsandboxedCommands`](/docs/en/settings-reference#sandbox-allowunsandboxedcommands) key to `false`, commands don't run, except for some [excluded commands](/docs/en/sandbox-setup#run-commands-outside-the-sandbox-with-excludedcommands). On most computers without [Git for Windows](/docs/en/setup#install-on-native-windows), PowerShell is Claude's only shell.

## Deploy a Bash sandboxing policy

To require Bash sandboxing, [deliver a policy as managed settings](/docs/en/managed-settings#delivery-mechanisms). Start with [one test computer per platform](#test-your-policy-on-one-machine-per-platform).

> [!WARNING]
>
> Some tools and commands [run unsandboxed](#plan-for-what-runs-outside-the-sandbox) under your policy, and developers can exclude more commands with the [`excludedCommands`](/docs/en/settings-reference#sandbox-excludedcommands) key. Bash sandboxing [isn't a security boundary](/docs/en/sandboxing).

This example policy requires Bash sandboxing, sets a managed list of allowed hosts, and denies two credential paths and one environment variable. Replace the hosts and credential entries with your own.

```json managed-settings.json theme={null}
{
  "sandbox": {
    "enabled": true,
    "failIfUnavailable": true,
    "allowUnsandboxedCommands": false,
    "autoAllowBashIfSandboxed": false,
    "enableWeakerNestedSandbox": false,
    "enableWeakerNetworkIsolation": false,
    "allowAppleEvents": false,
    "allowNestedUserNamespaces": false,
    "allowNewRepositories": false,
    "filesystem": { "disabled": false },
    "network": {
      "allowManagedDomainsOnly": true,
      "allowedDomains": ["git.example.com", "packages.example.com"],
      "allowAllUnixSockets": false,
      "allowLocalBinding": false
    },
    "credentials": {
      "files": [
        { "path": "~/.aws/credentials", "mode": "deny" },
        { "path": "~/.ssh", "mode": "deny" }
      ],
      "envVars": [{ "name": "GITHUB_TOKEN", "mode": "deny" }]
    }
  }
}
```

The following table shows what each key in the example policy does once you deploy it:

| Key | Result |
| - | - |
| [`enabled`](/docs/en/settings-reference#sandbox-enabled) | Claude Code turns on Bash sandboxing and uses the managed value over any value a developer sets |
| `failIfUnavailable` | Claude Code exits when sandboxing fails its startup check, such as with a missing package, and [refuses sandboxed commands](/docs/en/sandbox-troubleshooting#commands-refused-with-sandbox-is-required) if sandboxing fails later in the session. After a later failure, excluded commands and commands a developer types [after `!`](/docs/en/interactive-mode#shell-mode-with-prefix) can run. |
| [`allowUnsandboxedCommands`](/docs/en/settings-reference#sandbox-allowunsandboxedcommands) | Claude Code ignores Claude's requests to [run a command unsandboxed](/docs/en/sandbox-setup#the-unsandboxed-retry-escape-hatch) |
| [`autoAllowBashIfSandboxed`](/docs/en/settings-reference#sandbox-autoallowbashifsandboxed) | Sandboxed commands follow permission rules and the permission mode. Set the key to `true` to turn on [auto-allow](/docs/en/sandbox-setup#auto-allow-mode), which approves most sandboxed Bash commands with no prompt. |
| [`network.allowManagedDomainsOnly`](/docs/en/settings-reference#sandbox-network-allowmanageddomainsonly), [`network.allowedDomains`](/docs/en/settings-reference#sandbox-network-alloweddomains) | The [sandbox network proxy](/docs/en/sandbox-reference#sandbox-network-proxy) refuses hosts you haven't allowed in managed settings, including [hosts Claude names for a command in auto mode](/docs/en/sandbox-reference#per-command-allowed-domains-in-auto-mode) |
| [`credentials`](/docs/en/settings-reference#sandbox-credentials) | The sandbox blocks reads of the listed paths, and Claude Code removes the listed variables from the environment it starts sandboxed commands with. If you deny `~/.ssh`, [git over SSH can fail](/docs/en/sandbox-troubleshooting#git-over-ssh-fails) in sandboxed commands. |
| The other keys set to `false` | [Settings that loosen sandboxing](#keep-developers-from-widening-the-policy) stay off |

If you remove the `failIfUnavailable` key from the example, Claude Code runs Bash commands unsandboxed when sandboxing fails its startup check.

Keep the `allowedDomains` list to the hosts your developers need, because sandboxed commands can send data to any allowed host. The sandbox network proxy filters by hostname, which can leave room for [domain fronting](/docs/en/agent-sdk/secure-deployment#sandbox-runtime).

### Keep iOS Simulator tools on in the desktop app

The [example policy](#enforce-sandboxing-with-managed-settings) can also turn off Claude's iOS Simulator tools on Claude Desktop v5.1231.0 or later, depending on [where you deploy it](/docs/en/desktop-ios-simulator#keep-simulator-tools-on-with-a-required-sandbox). If your developers need the tools, set [`allowMobileSimulatorToolsOutsideSandbox`](/docs/en/desktop-ios-simulator#keep-simulator-tools-on-with-a-required-sandbox) to `true`. Builds and apps that Claude starts with these tools run outside the sandbox.

### Send sandboxed traffic through a corporate proxy

If your network uses a corporate proxy, set the `HTTPS_PROXY` or `HTTP_PROXY` [environment variable](/docs/en/network-config#proxy-configuration) to an `http://` or `https://` URL. The [sandbox network proxy](/docs/en/sandbox-reference#sandbox-network-proxy) then checks each host against your allowed and denied domains, and sends allowed traffic on through your corporate proxy.

### Test your sandboxing policy on one computer per platform

Test your policy with the programs your teams use, including programs that write to the macOS Keychain.

**1. Confirm your policy loaded**

Run `/status` at the Claude Code prompt. The `Setting sources` line lists [`Enterprise managed settings`](/docs/en/managed-settings#read-the-source-in-/status).

**2. Confirm a write outside the project fails**

In a terminal, open a project folder other than your home folder and run `claude --permission-mode manual`. Ask Claude to run `touch ~/sandbox-probe`, and approve the command. The command [fails](/docs/en/sandbox-setup#confirm-commands-run-inside-the-sandbox) with `Read-only file system` on Linux and WSL2, or `Operation not permitted` on macOS.

When a program your teams use fails under the policy, find the setting for its error in [Troubleshoot Bash sandboxing](/docs/en/sandbox-troubleshooting). Then add that setting to your managed settings.

## Limit what developers and repositories can change

Developers can loosen Bash sandboxing through their user settings, and repositories through their `.claude` settings files. These sections show which settings you can lock.

### Limit which sandbox settings developers can change

Developers can loosen Bash sandboxing in `~/.claude/settings.json` or with the `--settings` flag.

This table lists settings you can lock against developer changes, with keys named by their path in the `sandbox` object:

| Setting | How to lock it in managed settings |
| - | - |
| `network.allowedDomains`, `WebFetch(domain:...)` allow rules, [`network.httpProxyPort`](/docs/en/settings-reference#sandbox-network-httpproxyport), [`network.socksProxyPort`](/docs/en/settings-reference#sandbox-network-socksproxyport) | Set `network.allowManagedDomainsOnly` to `true`. Otherwise, traffic a developer sends through their own proxy port skips your managed allowed and denied domains. |
| [`filesystem.allowRead`](/docs/en/settings-reference#sandbox-filesystem-allowread) | Set [`filesystem.allowManagedReadPathsOnly`](/docs/en/settings-reference#sandbox-filesystem-allowmanagedreadpathsonly) to `true` |
| [`credentials.preset`](/docs/en/settings-reference#sandbox-credentials-preset) | Set the key to `"standard"`. Requires Claude Code v2.1.341 or later. Developers can still open a location that's [hidden by default](/docs/en/sandbox-reference#credentials-hidden-by-default), such as with a `filesystem.allowRead` entry. [Some Claude Desktop sessions](/docs/en/sandbox-reference#hidden-credentials-in-claude-desktop) ignore the key, so add managed `deny` entries for the locations to hide there. |
| [`filesystem.disabled`](/docs/en/settings-reference#sandbox-filesystem-disabled), [`enableWeakerNestedSandbox`](/docs/en/settings-reference#sandbox-enableweakernestedsandbox), [`enableWeakerNetworkIsolation`](/docs/en/settings-reference#sandbox-enableweakernetworkisolation), [`allowAppleEvents`](/docs/en/settings-reference#sandbox-allowappleevents), [`allowNestedUserNamespaces`](/docs/en/settings-reference#sandbox-allownestedusernamespaces), [`allowNewRepositories`](/docs/en/settings-reference#sandbox-allownewrepositories), [`network.allowAllUnixSockets`](/docs/en/settings-reference#sandbox-network-allowallunixsockets), [`network.allowLocalBinding`](/docs/en/settings-reference#sandbox-network-allowlocalbinding) | Set each key to `false` |

Developers can add entries to the following keys, on top of your managed entries:

* `excludedCommands`
* [`filesystem.allowWrite`](/docs/en/settings-reference#sandbox-filesystem-allowwrite)
* [`filesystem.ask`](/docs/en/settings-reference#sandbox-filesystem-ask)
* [`network.allowUnixSockets`](/docs/en/settings-reference#sandbox-network-allowunixsockets)
* [`network.allowMachLookup`](/docs/en/settings-reference#sandbox-network-allowmachlookup)
* [`ignoreViolations`](/docs/en/settings-reference#sandbox-ignoreviolations)

Developers can also add paths that sandboxed commands can write to with [`Edit` allow rules](/docs/en/sandbox-reference#permission-rules), the `permissions.additionalDirectories` setting, and the `--add-dir` flag.

### Limit how a repository can loosen Bash sandboxing

A repository's `.claude/settings.json` and `.claude/settings.local.json` files can contain entries that loosen Bash sandboxing. You can have Claude Code ignore some of those entries. Requires Claude Code v2.1.285 or later.

In managed settings, set the `sandbox.enabled` key to `true` and make either of the following changes:

* Set the `sandbox.network.allowManagedDomainsOnly` key to `true`
* Set the `sandbox.allowUnsandboxedCommands` key to `false`. You can also set `allowUnsandboxedCommands` to `false` with the `--settings` flag, unless managed settings set it to `true`.

The [example policy](#enforce-sandboxing-with-managed-settings) makes both changes.

After either change, Claude Code ignores these repository entries for sandboxed commands:

| Repository setting | Entries Claude Code ignores |
| - | - |
| `excludedCommands`, `ignoreViolations`, `allowedDomains`, `allowUnixSockets`, `allowMachLookup` | List entries |
| `httpProxyPort`, `socksProxyPort` | Port values |
| `allowWrite`, `Edit` allow rules, `additionalDirectories` | Write paths |
| `WebFetch` allow rules | Hosts |
| `enableWeakerNestedSandbox`, `enableWeakerNetworkIsolation`, `allowAllUnixSockets`, `allowLocalBinding` | A `true` value |
| `enabled`, `failIfUnavailable` | A `false` value, when that key is `true` in user settings |
| `allowRead` | Network paths, paths with a wildcard other than a trailing `/**`, and paths at or under a path denied in managed settings, `--settings`, or user settings |

If a repository needs one of these entries, move the entry to managed settings. Developers might see no notice when Claude Code ignores a repository entry.

Claude Code still applies a repository's deny entries and its `autoAllowBashIfSandboxed` value. To control auto-allow, set the `autoAllowBashIfSandboxed` key in your policy.

## Plan for tools and commands that run unsandboxed

Some tools and programs run outside the file, host, and credential limits in your sandboxing policy. The following list shows the separate control for each:

* **Claude's file and web tools**: add [permission rules](/docs/en/permissions#tool-specific-permission-rules), such as [`Read` deny rules](/docs/en/permissions#read-and-edit)
* **Command hooks**: see the [`allowManagedHooksOnly`](/docs/en/settings-reference#allowmanagedhooksonly) key
* **Local MCP servers**: see [managed MCP](/docs/en/managed-mcp)
* **Other processes**: see [tools and commands that run unsandboxed](/docs/en/sandbox-reference#what-runs-outside-the-sandbox)

Some shell commands and sessions can also run outside your policy's limits:

* **Excluded commands**: commands matching an `excludedCommands` entry from you or [a developer](#keep-developers-from-widening-the-policy) can run unsandboxed and reach the same files, credentials, and hosts as the developer
* **Typed commands**: commands a developer types [after `!`](/docs/en/interactive-mode#shell-mode-with-prefix) run unsandboxed in most sessions
* **Anthropic-hosted sessions**: in an [Anthropic-hosted environment](/docs/en/cloud-environments), Claude Code [can start](/docs/en/settings-reference#sandbox-failifunavailable) with sandboxing dependencies missing, and then runs commands unsandboxed

## Next steps

These pages explain how to fix sandboxing errors, what sandboxed commands can reach, and what each sandbox setting does:

* [Fix Bash sandboxing errors](/docs/en/sandbox-troubleshooting)
* [Look up what sandboxed commands can reach](/docs/en/sandbox-reference)
* [Look up sandbox settings](/docs/en/settings-reference#sandbox-settings)