# Choose a sandbox environment
Source: https://code.claude.com/docs/en/sandbox-environments

Compare Claude Code sandbox options: the built-in sandboxed Bash tool, sandbox runtime, dev containers, Docker, and VMs. Choose the right isolation for your threat model.

Isolating Claude Code limits which files a session can change and what it can reach on the network. This matters most when you let Claude work with fewer permission prompts or run it unattended.

Claude Code can run in several kinds of isolated environments, ranging from a lightweight per-command sandbox to a fully separate virtual machine. This page compares them by what they isolate and what they require, helps you choose one for your threat model, and shows how to enforce that choice across an organization.

> [!NOTE]
>
> For the broader security model, see [Security](/docs/en/security). For Agent SDK deployments, see [Secure deployment](/docs/en/agent-sdk/secure-deployment).

## Compare sandboxing approaches

The first two approaches in the table below run on the host operating system without containers. The rest use a container or virtual machine.

| Approach | What is isolated | Requires Docker | Setup effort |
| :- | :- | :- | :- |
| [Sandboxed Bash tool](#sandboxed-bash-tool) | Bash, PowerShell, and Monitor tool commands and their child processes | No | Minimal on macOS; low on Linux and WSL2 |
| [Sandbox runtime](#sandbox-runtime) | The whole Claude Code process, including file tools, MCP servers, and hooks | No | Low |
| [Dev container](#dev-containers) | Full development environment | Yes | Medium |
| [Custom container](#custom-container) | Full development environment | Yes | Medium to high |
| [Virtual machine](#virtual-machine) | Full operating system | No | High |
| [Cloud sessions](#cloud-sessions) | By default, shell commands and file edits in a VM hosted by Anthropic | No | None; requires a Claude subscription, and a connected GitHub account to clone a GitHub repository |

The [sandboxed Bash tool](/docs/en/sandboxing) is built into Claude Code and restricts Bash commands. Built-in file tools, MCP servers, and hooks still run directly on your host. The sandbox runtime and your own container or VM put the whole Claude Code process inside the isolation boundary, so file tools, MCP servers, and hooks are restricted too.

> [!WARNING]
>
> Anyone who can choose the commands Claude runs, for example through a malicious repository, can [get around the sandboxed Bash tool](/docs/en/sandboxing). With any approach, a session that can reach the network can leak data Claude can read. A session that can write to your project directory can change the code in it.
>
> Isolation also does not change what is sent to the model. Your prompts and the files Claude reads are transmitted to the Anthropic API or your configured provider with or without a sandbox. See [Data usage](/docs/en/data-usage) for what Claude Code sends and how to reduce it.

## Choose an approach

Match your goal to a row below, then read the detail section that follows.

| You want to | Start with |
| :- | :- |
| Reduce permission prompts outside [auto mode](/docs/en/permission-modes#eliminate-prompts-with-auto-mode) on your own machine | The [sandboxed Bash tool](/docs/en/sandboxing) in auto-allow mode, configured with `/sandbox` |
| Let Claude work unattended with `--dangerously-skip-permissions` or auto mode | The preconfigured [dev container](/docs/en/devcontainer), any container or VM, or the [sandbox runtime](#sandbox-runtime) |
| Isolate MCP servers and hooks as well as Bash, without Docker | The sandbox runtime |
| Standardize a sandboxed environment across a team | The preconfigured [dev container](/docs/en/devcontainer), copied into your repository |
| Use Claude Code from a device with no local setup | A [cloud session](/docs/en/claude-code-on-the-web), which requires a Claude subscription, and a connected GitHub account to clone a GitHub repository |
| Require isolation for every developer in your organization | [Enforce isolation across an organization](#enforce-isolation-across-an-organization) |
| Work on a native Windows host | A container or VM, or run the Bash sandbox inside WSL2 |

### How isolation relates to permission modes

[Permission modes](/docs/en/permission-modes) decide whether a tool call runs and whether you are prompted first. Isolation restricts what a command can access once it runs. The two work together: when a permission mode lets actions run without asking you, an isolation boundary limits what those actions can reach.

When you pass `--dangerously-skip-permissions`, Claude acts without asking you first. The [actions no mode auto-approves](/docs/en/permission-modes#actions-no-mode-auto-approves) still apply.

With no prompts to catch mistakes, the isolation boundary you choose is what protects your system. Always run `--dangerously-skip-permissions` sessions inside a container, a VM, or the [sandbox runtime](#sandbox-runtime), so that file tools, MCP servers, and hooks are also inside the boundary. On Linux and macOS, Claude Code refuses to start with this flag when running as root, so run the container, VM, or sandbox runtime as a non-root user.

[Auto mode](/docs/en/permission-modes#eliminate-prompts-with-auto-mode) replaces the prompt with a classifier that reviews actions. The classifier is a per-action control, not an isolation boundary, so an isolation boundary still adds defense in depth for unattended runs, and is not required the way it is for `--dangerously-skip-permissions`.

The [sandboxed Bash tool](#sandboxed-bash-tool) on its own constrains only shell commands, so it is not sufficient for fully unattended runs in either mode. You can layer approaches: running the sandboxed Bash tool inside a container or VM gives you OS-level command restrictions on top of the outer environment boundary. For how the Bash sandbox itself interacts with permission rules and modes, see [How sandboxing relates to permissions and permission modes](/docs/en/sandboxing#how-sandboxing-relates-to-permissions-and-permission-modes).

## Sandboxed Bash tool

> [!NOTE]
>
> This option does not support native Windows. On Windows hosts, use WSL2 or one of the container or VM approaches below.

The sandboxed Bash tool is built into Claude Code. It uses operating system primitives to restrict the filesystem and network access of Bash, PowerShell, and Monitor tool commands Claude runs.

Run the `/sandbox` command to open the sandbox panel and choose a mode. [Set up Bash sandboxing](/docs/en/sandbox-setup) covers the sandbox modes and how to change what sandboxed commands can reach.

The per-command sandbox does not cover everything that runs in a session:

* Other [built-in tools](/docs/en/tools-reference) such as Read, Edit, and WebFetch run inside the Claude Code process and do not spawn arbitrary code. [Permission rules](/docs/en/permissions) for path or domain gate them instead.
* [MCP](/docs/en/mcp) servers, [command hooks](/docs/en/hooks#command-hook-fields), and [plugin monitors](/docs/en/plugins/components#monitors) are separate processes that run unconstrained on the host. For other processes that run this way, see [What runs outside the sandbox](/docs/en/sandbox-reference#what-runs-outside-the-sandbox).

To put built-in tools, MCP servers, and hooks all behind one OS boundary, run the whole Claude Code process inside the [sandbox runtime](#sandbox-runtime), the [dev container](#dev-containers), or a [custom container](#custom-container).

## Sandbox runtime

The [`@anthropic-ai/sandbox-runtime`](https://github.com/anthropics/sandbox-runtime) package wraps an entire process in the same Seatbelt or bubblewrap isolation that the built-in Bash sandbox uses. Running Claude Code through the runtime constrains the session's tools, hooks, and MCP servers as well as shell commands. The runtime is a beta research preview, and its configuration format may change as the package evolves.

This section covers what you configure and what the runtime enforces on its own. For deploying the runtime in Agent SDK applications, see the [secure deployment guide](/docs/en/agent-sdk/secure-deployment#sandbox-runtime).

### Set up and launch the runtime

On Linux and WSL2, the runtime relies on the same `bubblewrap` and `socat` packages as the built-in sandbox, plus `ripgrep`, which Claude Code bundles but the standalone runtime resolves from your PATH. Install `bubblewrap` and `socat` as described in [Set up Linux and WSL2](/docs/en/sandboxing#set-up-linux-and-wsl2), and `ripgrep` from your distribution's package manager. On macOS you need no additional packages. The runtime uses the built-in Seatbelt sandbox there.

By default the runtime denies network access and confines writes to a small set of built-in runtime paths, so configure it before launching Claude Code through it. Put your configuration in `~/.srt-settings.json`, or in a file you pass with `--settings`. The package [README](https://github.com/anthropics/sandbox-runtime) documents the configuration schema.

Allow write access to at least:

* Your project directory.
* Claude Code's configuration paths `~/.claude` and `~/.claude.json`.
* The directory where Claude Code writes runtime files. Unless you set [`CLAUDE_CODE_TMPDIR`](/docs/en/env-vars), that directory is:
  * **Linux and WSL2**: `/tmp/claude`
  * **macOS**: `/private/tmp`. `/tmp` is a symlink to that directory, and Seatbelt checks the resolved path.

On Linux and WSL2, the runtime applies write grants only to paths that already exist, and a restart can clear `/tmp`.

To make those grants apply there, create `~/.claude`, `~/.claude.json`, and the directory for runtime files before you first start Claude Code and after each restart:

```bash theme={null}
mkdir -p ~/.claude "${CLAUDE_CODE_TMPDIR:-/tmp/claude}" && { [ -f ~/.claude.json ] || echo '{}' > ~/.claude.json; }
```

Allow the network domains your session needs:

* `api.anthropic.com`, or your configured provider's endpoint. On a third-party provider, keep `api.anthropic.com` as well: the WebFetch domain safety check still calls it by default unless you set `skipWebFetchPreflight: true`.
* `claude.ai` and `platform.claude.com`, which [OAuth sign-in and token refresh](/docs/en/network-config#network-access-requirements) require.

Install the runtime globally, under a prefix outside every path you allow writes to:

```bash theme={null}
npm install -g @anthropic-ai/sandbox-runtime
```

Once the settings file is in place, launch Claude Code through the runtime from your project directory:

```bash theme={null}
srt claude
```

Claude Code starts inside the sandbox with the filesystem and network boundaries you configured. The same `srt` command works for sandboxing standalone MCP servers or other helper processes.

### What the runtime blocks on its own

The runtime blocks the highest-risk writes without any configuration from you:

* `denyWrite` takes precedence over `allowWrite`.
* At the project root, the runtime denies `.git/hooks`, denies `.git/config` unless you set `filesystem.allowGitConfig: true`, and denies `.mcp.json`, `.claude/commands`, `.claude/agents`, and shell startup files.
* On macOS, these denies are checked when a write happens, so they also cover nested files and repositories created during the session.
* On Linux and WSL2, the runtime builds the deny list once at launch. It reliably covers the project root, makes a best-effort shallow scan for nested copies that exist at that point, and does not cover anything the session creates later, such as `git init`, `git clone`, or scaffolding. The README's `mandatoryDenySearchDepth` section describes the scan's exact semantics.
* If `~/.srt-settings.json` doesn't exist and you don't pass `--settings`, the runtime starts anyway. It blocks network access and confines writes to built-in runtime paths such as `/tmp/claude`, `~/.npm/_logs`, and `~/.claude/debug`. Don't take a clean start as proof your settings loaded.
* If the settings file exists but is empty, unreadable, or invalid, the runtime refuses to start, whether it's `~/.srt-settings.json` or a file you pass with `--settings`. It also refuses to start if the `--settings` file doesn't exist.

Your write grants still include other paths Claude Code loads configuration from, so deny those with `denyWrite`. A sandboxed session that can write them can persist hooks, permission rules, or MCP servers that run unsandboxed the next time you launch Claude Code.

### After unattended runs

Review the paths you kept writable. On Linux and WSL2, also review anything the session created.

## Dev containers

A dev container runs Claude Code inside a Docker container that VS Code or a compatible editor manages, with your project mounted in. You can define your own with a `.devcontainer/` directory in your repository.

The claude-code repository publishes an [example dev container](/docs/en/devcontainer) with a default-deny iptables firewall as a starting point. Copy it into your repository and adjust the firewall allowlist, base image, and pinned Claude Code version to fit your environment.

## Custom container

You can run Claude Code in any Docker or OCI container image with your own network policies, mounted volumes, and seccomp profiles. This is the most common path for organizations with existing container infrastructure or CI runners.

Several managed sandbox and remote execution services can host the container for you. The same checklist applies as for any container you operate: review what is mounted writable, what credentials and tokens are reachable inside it, and what the network egress policy allows.

> [!NOTE]
>
> You can layer the built-in Bash sandbox inside the container for per-command restrictions. Unprivileged containers need the `enableWeakerNestedSandbox` setting, described under [`Can't mount proc on /newroot/proc`](/docs/en/sandbox-troubleshooting#bubblewrap-fails-to-start-inside-a-container).

## Virtual machine

A dedicated virtual machine provides the strongest separation, with its own kernel and, in cloud or microVM deployments, its own virtualized hardware. Options include cloud instances, local hypervisors, and microVMs such as Firecracker. Use this approach when your security policy requires kernel-level separation between the agent and the host, or when no host-level approach meets your compliance requirements.

[Docker Sandboxes](https://docs.docker.com/ai/sandboxes/) is a standalone product from Docker that can run Claude Code in a microVM with its own Docker daemon.

## Cloud sessions

By default, a [cloud session](/docs/en/claude-code-on-the-web) runs its shell commands and file edits in an isolated, Anthropic-managed virtual machine. A network proxy enforces a default allowlist, and a separate proxy holds your GitHub token outside the sandbox while issuing scoped credentials for repository access inside it. Sessions your organization routes to a [self-hosted environment](/docs/en/self-hosted-environments) run on infrastructure you provision instead, where isolation, egress control, and git credentials are your deployment's responsibility.

Use this approach when you want commands to run in a VM without provisioning infrastructure, or when you delegate tasks from a device with no local development environment. It requires:

* **Subscription**: a Claude subscription
* **GitHub**: a connected GitHub account to work in a GitHub repository. When you launch from the CLI with `--cloud`, you don't need one if Claude Code [bundles and uploads your local repository](/docs/en/claude-code-on-the-web#send-local-repositories-without-github)

See [Use Claude Code in the cloud](/docs/en/claude-code-on-the-web) for plan availability and GitHub authentication options.

## Enforce isolation across an organization

Individual developers can opt into any of the sandboxing approaches on this page. What an organization can enforce, and with which tools, depends on the approach:

* **Built-in Bash sandbox**: the only approach Claude Code enforces itself. Deliver the `sandbox` settings keys through [managed settings](/docs/en/managed-settings#delivery-mechanisms), either as a file managed by your MDM or from claude.ai as [server-managed settings](/docs/en/server-managed-settings). Start from the [example sandbox policy](/docs/en/sandbox-admin-config#enforce-sandboxing-with-managed-settings).
* **Dev containers**: commit the [example dev container](/docs/en/devcontainer) to your repositories to standardize the environment across a team. This is a convention rather than an enforcement boundary, because Claude Code does not require a container. If developers should not be able to run Claude Code outside it, enforce that with your organization's device management or software allowlisting tools.
* **Custom containers and VMs**: distribute Claude Code through the approved image and use your organization's device management or software allowlisting tools to prevent installation outside it.

## See also

These pages cover configuration and policy details for the sandboxing approaches on this page.

* [Sandboxing](/docs/en/sandboxing): configure the built-in sandboxed Bash tool
* [Dev container](/docs/en/devcontainer): the preconfigured Docker development container
* [Security](/docs/en/security): the full Claude Code security model
* [Secure deployment](/docs/en/agent-sdk/secure-deployment): isolation guidance for Agent SDK applications
* [Settings](/docs/en/settings-reference#sandbox-settings): all sandbox configuration keys, including managed settings delivery