# Bash sandboxing reference
Source: https://code.claude.com/docs/en/sandbox-reference

Reference for Bash sandboxing: default access, what runs outside the sandbox, new hosts by permission mode, and sandbox settings files.

Bash sandboxing is a Claude Code feature in which your operating system limits where the shell commands Claude runs can write files and which network hosts they can reach. This page lists what sandboxed commands can reach, what runs outside the sandbox, and which requests your permission mode still decides. The [Bash sandboxing overview](/docs/en/sandboxing) explains how sandboxing works, and the [settings reference](/docs/en/settings-reference#sandbox-settings) describes each setting.

## What sandboxed commands can reach

These sections list what a sandboxed command can write, read and connect to by default, and which permission settings change that access.

### Default access for sandboxed commands

The following table shows what a sandboxed command can reach before you change any sandbox settings:

| What the command touches | What it can reach by default |
| :- | :- |
| Writing files | Your [working directories](/docs/en/permissions#working-directories), a temporary folder at `$TMPDIR`, and [some other folders](/docs/en/settings-reference#sandbox-filesystem) |
| Reading files | Most files you can read on the computer running Claude Code, including credential files such as `~/.npmrc` and `~/.kube/config`. Some [common credential locations are hidden](#credentials-hidden-by-default) |
| Environment variables | Claude Code's environment, including secrets such as `GITHUB_TOKEN` if you exported them |
| Network | Hosts on your [allowed list](/docs/en/sandbox-setup#network-isolation), which starts empty |

A host is a website or server, named by its domain, such as `example.com`. For other hosts, [your permission mode decides](#hosts-outside-your-allowed-domains) whether you're asked, the command connects, or it's blocked.

[Set up Bash sandboxing](/docs/en/sandbox-setup#configure-sandboxing) shows how to allow other folders and hosts, or deny credentials.

### Credentials hidden by default

On macOS, Linux, and WSL2, the sandbox hides these credential locations from sandboxed commands by default. This includes sandboxed commands on [self-hosted runners](/docs/en/self-hosted-environments). Requires Claude Code v2.1.341 or later. [Some Claude Desktop sessions](#hidden-credentials-in-claude-desktop) leave these locations readable.

| Credentials | Hidden location |
| :- | :- |
| SSH | `~/.ssh` except `known_hosts`, `allowed_signers`, and up to 100 `*.pub` files |
| AWS | `~/.aws` |
| Google Cloud | `~/.config/gcloud` |
| Azure | `~/.azure` |
| Okta | `~/.okta` |
| Vault | `~/.vault-token` |
| Terraform | `~/.terraform.d/credentials.tfrc.json` and `~/.terraformrc` |
| GnuPG | `~/.gnupg` |
| Claude Code | Its sign-in token files |

> [!WARNING]
>
> The list applies only to sandboxed commands. Claude's Read tool, unsandboxed retries, and [other things that run outside the sandbox](#what-runs-outside-the-sandbox) can still read these locations. To block the Read tool, add a [deny rule](/docs/en/permissions) such as `Read(~/.aws/**)`.
>
> [Disabling filesystem isolation](/docs/en/settings-reference#sandbox-filesystem-disabled) can turn the whole list off. On Linux and WSL2, so can setting [`CLAUDE_CODE_SUBPROCESS_ENV_SCRUB`](/docs/en/env-vars#what-the-subprocess-environment-scrub-removes).
>
> Each of these can also let sandboxed commands read a hidden location:
>
> * You start Claude Code inside the location.
> * You grant write access to the location, such as with `--add-dir` or [`filesystem.allowWrite`](/docs/en/settings-reference#sandbox-filesystem-allowwrite) in your user settings.
> * On Linux and WSL2, the location is created or replaced after a command starts.

Credentials for npm, the GitHub CLI, Git over HTTPS, Docker, and Kubernetes stay readable, because everyday commands use them. Environment variables, the macOS Keychain, API keys saved in `~/.claude.json`, and credentials stored in other locations aren't covered. On WSL2, credentials in your Windows profile also aren't covered. To protect another file or an environment variable, [add your own entry](/docs/en/sandbox-setup#protect-credentials).

To let sandboxed commands read one location again, add its exact path to [`filesystem.allowRead`](/docs/en/settings-reference#sandbox-filesystem-allowread) in your user settings. To turn the whole list off, set [`sandbox.credentials.preset`](/docs/en/settings-reference#sandbox-credentials-preset) to `"none"` in the same file. If your organization [restricts `allowRead` to managed settings](/docs/en/settings-reference#sandbox-filesystem-allowmanagedreadpathsonly), ask your administrator to make the change. A repository you trust can still read these locations through hooks, MCP servers, and anything else that [runs outside the sandbox](#what-runs-outside-the-sandbox).

### Hidden credentials in Claude Desktop

In some sessions in Claude Desktop's **Code** tab, sandboxed commands can read the [credential locations that are hidden by default](#credentials-hidden-by-default), even if you set [`sandbox.credentials.preset`](/docs/en/settings-reference#sandbox-credentials-preset) to `"standard"`.

Which Desktop sessions hide these locations can change, so configure each location you need hidden or readable even if your sandboxed commands already work. To choose what sandboxed commands can read in both Desktop and terminal sessions, edit `~/.claude/settings.json` on the machine that runs the session:

* **To hide a location**: add a `deny` entry to [`sandbox.credentials.files`](/docs/en/sandbox-setup#protect-credentials) for its path, such as `~/.aws` or `~/.claude/.credentials.json`
* **To let commands read a location that your session hides by default**: add its exact path to [`sandbox.filesystem.allowRead`](/docs/en/settings-reference#sandbox-filesystem-allowread). If your organization [restricts `allowRead` to managed settings](/docs/en/settings-reference#sandbox-filesystem-allowmanagedreadpathsonly), ask your administrator to add the entry.

If you're an administrator, check [when Claude Code applies the policy Desktop passes to it](/docs/en/managed-settings#let-an-embedding-host-add-policy) before you add managed settings. Unless your [highest-priority managed source](/docs/en/managed-settings#how-claude-code-combines-managed-sources) sets [`parentSettingsBehavior`](/docs/en/settings-reference#parentsettingsbehavior) to `"merge"`, Claude Code can drop that policy, which turns the sandbox off if only Desktop turned it on. On Windows, if you create a managed settings file, users also lose WSL sessions until you [allow them](/docs/en/admin-setup#wsl-sessions-in-claude-code-desktop).

### Block reads outside your working directories

Sandboxed commands can read files in your home folder by default. To limit those reads, set the [`permissions.blockReadsOutsideWorkingDirectories`](/docs/en/settings-reference#permissions-blockreadsoutsideworkingdirectories) key to `true` in a [settings file](#settings-files-for-sandbox-settings). Requires Claude Code v2.1.257 or later.

The key limits what sandboxed commands can read in your home folder and in common mount points, such as `/mnt`. They can still read your [working directories](/docs/en/permissions#working-directories) and some files that Git and Claude Code need. Claude's file tools, such as Read and Grep, also refuse most reads outside your working directories. The settings reference lists [what stays readable and when the block skips sandboxed commands](/docs/en/settings-reference#sandboxed-commands-under-the-block).

### Configuration files that sandboxed writes can fail on

A sandboxed command's writes to some configuration files can fail, even inside your working directories. Such files include `.claude` settings files, `.mcp.json`, `.git/hooks`, `.git/config`, `.zshrc`, `.vscode`, `.idea`, and most of `~/.claude`. For example, `git config user.name "Your Name"` writes to `.git/config` and can fail. Edit these configuration files yourself, outside Claude Code.

To see more paths for your session, run `/sandbox` and check the **Writes denied** row on the **Config** tab.

### Permission rules that change sandbox access

Claude Code can apply the following [permission rules](/docs/en/permissions) from your [settings files](#settings-files-for-sandbox-settings) to sandboxed commands:

* **Domains**: `WebFetch(domain:host)` allow and deny rules. The **Yes, and don't ask again** option on a network prompt adds one of these allow rules.
* **Write paths**: `Edit(path)` allow and deny rules
* **Read paths**: `Read(path)` deny rules

To name a domain in a rule, write an exact host such as `example.com` or a subdomain wildcard such as `*.example.com`. The sandbox can ignore a wildcard later in the name, such as `example.*`.

Before you use a wildcard in an `Edit(path)` or `Read(path)` rule, check [where wildcards work in sandbox paths](/docs/en/settings-reference#where-wildcards-work-in-sandbox-paths).

### Sandbox network proxy

By default, the operating system blocks a sandboxed command's direct network connections, so the command connects through a sandbox network proxy on your computer. The proxy checks each host against your allowed and denied domains.

Most database drivers ignore the proxy's environment variables, such as `HTTPS_PROXY`, so they fail to connect, even to hosts you allow. [Troubleshoot Bash sandboxing](/docs/en/sandbox-troubleshooting#tools-that-ignore-the-proxy) shows how to run such programs.

> [!WARNING]
>
> The proxy checks hostnames, which can leave room for [domain fronting](/docs/en/agent-sdk/secure-deployment#sandbox-runtime).

## What runs outside the sandbox

Sandboxing covers the shell commands Claude runs with the Bash, PowerShell, and Monitor tools, and the programs those commands start. Claude's file and web tools, such as Read, Edit, Write, WebFetch, and WebSearch, run outside the sandbox and follow your [permission rules](/docs/en/permissions). Apps that Claude controls through [computer use](/docs/en/computer-use) run unsandboxed too, and so do the git commands Claude Code runs for features such as [worktrees](/docs/en/worktrees).

Programs configured in Claude Code can run with the same access you have on your computer, for example:

* Command [hooks](/docs/en/hooks)
* Local [MCP servers](/docs/en/mcp)
* [Plugin](/docs/en/plugins/security#understand-what-a-plugin-can-do) LSP servers and monitors
* [Mods](/docs/en/plugins/mods/overview#what-a-mod-can-reach)
* Your [status line](/docs/en/statusline) command and [`apiKeyHelper`](/docs/en/settings-reference#apikeyhelper) script

Shell commands can run unsandboxed too, for example:

* Commands you [exclude](/docs/en/sandbox-setup#run-commands-outside-the-sandbox-with-excludedcommands)
* Commands Claude [retries outside the sandbox](/docs/en/sandbox-setup#the-unsandboxed-retry-escape-hatch)
* Commands you type [after `!` at the Claude Code prompt](/docs/en/interactive-mode#shell-mode-with-prefix)
* Commands Claude runs when [sandboxing fails to start](/docs/en/sandbox-setup#require-a-working-sandbox)

To limit tools and commands that run outside the sandbox, run Claude Code (local mode) in a [container or virtual machine](/docs/en/sandbox-environments) with a network allowlist.

### Git data written inside the sandbox

A sandboxed command can write to parts of your repository's `.git` folder. If it plants malicious files there, git may write files or run programs outside the sandbox the next time you, Claude Code, or CI runs git.

To lower this risk, use [auto mode](/docs/en/permission-modes#eliminate-prompts-with-auto-mode) with the [regular permissions](/docs/en/sandbox-setup#sandbox-modes) sandbox mode, or [block writes](/docs/en/settings-reference#sandbox-filesystem-denywrite) to the `.git` folder. In a linked worktree, block the main repository's `.git` folder. If you block writes, git commands that write, such as `git commit`, fail inside the sandbox.

## Approvals while sandboxing is on

These sections list requests your [permission mode](/docs/en/permission-modes) still decides, and the commands [auto-allow](/docs/en/sandbox-setup#auto-allow-mode) can still ask about.

### New hosts and unsandboxed commands by permission mode

While sandboxing is on, your permission mode still decides when a command tries to connect to a host you haven't allowed. Your permission mode also decides when Claude asks to run a command unsandboxed, such as after a failure. A denied domain, the `strictAllowlist` setting, or the managed `allowManagedDomainsOnly` setting can [refuse a host](/docs/en/sandbox-troubleshooting#connection-blocked-by-network-allowlist) before your permission mode sees it.

This table shows what each permission mode does with both requests, in both [sandbox modes](/docs/en/sandbox-setup#sandbox-modes) and even with an empty list of allowed domains:

| Permission mode | Host you haven't allowed | Unsandboxed command needing approval |
| :- | :- | :- |
| Manual, `acceptEdits` | You're asked | You're asked |
| `auto` | Claude can name the host in the command's `allowed_domains` parameter for the [classifier](/docs/en/permission-modes#how-the-classifier-evaluates-actions) to review with the command. Hosts Claude didn't name can be blocked | The classifier decides, apart from [actions no mode auto-approves](/docs/en/permission-modes#actions-no-mode-auto-approves) |
| `plan` | The command can connect if `bypassPermissions` mode is available. Otherwise, you're asked | See [how plan mode handles commands](/docs/en/permission-modes#analyze-before-you-edit-with-plan-mode) |
| `dontAsk` | Blocked | Denied |
| `bypassPermissions` | The command can connect with no network prompt | The command can run with no permission prompt, apart from [actions no mode auto-approves](/docs/en/permission-modes#actions-no-mode-auto-approves) |

Some unsandboxed commands can skip approval, for example:

* Unsandboxed retries and [excluded commands](/docs/en/sandbox-setup#run-commands-outside-the-sandbox-with-excludedcommands) that match an allow rule such as `Bash(curl *)`
* Read-only excluded commands
* Excluded filesystem commands, such as `mkdir` and `touch`, in `acceptEdits` mode

### Commands auto-allow can still ask about

With [auto-allow](/docs/en/sandbox-setup#auto-allow-mode) on, Claude Code approves most sandboxed Bash commands with no prompt. Claude Code can still ask about or block sandboxed commands, for example:

* Commands that match a [Bash deny rule](/docs/en/permissions#bash-rule-limits), or an [ask rule](/docs/en/permissions#how-permissions-interact-with-sandboxing) such as `Bash(git push *)`
* Some commands that name a path under a [`Read` or `Edit` deny rule](/docs/en/permissions#read-and-edit), even one in the [`allowRead` list](/docs/en/settings-reference#sandbox-filesystem-allowread). Requires Claude Code v2.1.345 or later
* A top-level `rm` or `rmdir` command on a recognized [critical path](/docs/en/permission-modes#which-paths-are-critical)
* PowerShell commands and some Monitor commands
* Commands in [plan mode](/docs/en/permission-modes#analyze-before-you-edit-with-plan-mode) or [auto mode](/docs/en/permission-modes#eliminate-prompts-with-auto-mode)
* Commands that set a variable first, such as `FOO=bar npm test`

## Settings files for sandbox settings

Add sandbox settings to one of these files. The file decides whether a setting applies across your projects or to one.

* **`~/.claude/settings.json`**: applies across projects.
* **`.claude/settings.local.json`**: applies to one project. Claude Code [can ignore entries in this file](/docs/en/sandbox-admin-config#repository-settings-under-an-admin-required-sandbox), such as when managed settings set `allowManagedDomainsOnly` to `true` or `allowUnsandboxedCommands` to `false`. [Background sessions](/docs/en/agent-view#settings-and-provider) read settings from the folder they run in.

## Related resources

These pages explain Bash sandboxing, its setup, and its errors.

* [Bash sandboxing overview](/docs/en/sandboxing): what sandboxing is and how it works with permissions
* [Set up Bash sandboxing](/docs/en/sandbox-setup): turn sandboxing on and allow folders, hosts, and programs
* [Troubleshoot Bash sandboxing](/docs/en/sandbox-troubleshooting): fixes for specific error messages