# Set up Bash sandboxing
Source: https://code.claude.com/docs/en/sandbox-setup

Choose a sandbox mode, turn on Bash sandboxing, check that it works, and change which folders, hosts, and credentials sandboxed commands can reach.

[Bash sandboxing](/docs/en/sandboxing) limits where Claude's shell commands can write and which websites and servers they can connect to. Use this page to turn it on and change those limits. Bash sandboxing [isn't a security boundary](/docs/en/sandboxing).

## Prerequisites

The packages you need for Bash sandboxing depend on your operating system.

> [tab] macOS
>
> Bash sandboxing runs on macOS with nothing to install.

> [tab] Linux and WSL2
>
> Install bubblewrap and socat, two programs the Linux sandbox uses. On Debian or Ubuntu, install both with this command, then restart Claude Code.
>
> ```bash theme={null}
> sudo apt-get install bubblewrap socat
> ```
>
> On Ubuntu, [AppArmor can stop bubblewrap from starting](/docs/en/sandbox-troubleshooting#apparmor-restriction-stops-bubblewrap).

> [tab] Windows
>
> On Windows, run Claude Code in [WSL2](/docs/en/setup#set-up-on-windows) to use Bash sandboxing, and install what the Linux and WSL2 tab lists.

## Turn on Bash sandboxing

To turn sandboxing on, choose one of two sandbox modes. Then turn sandboxing on for [one project](#turn-on-for-one-project) or across projects, and run two test commands.

If you use [auto mode](/docs/en/permission-modes#eliminate-prompts-with-auto-mode), restart Claude Code after turning sandboxing on. After the restart, Claude can [list the websites and servers a command needs](/docs/en/sandbox-reference#per-command-allowed-domains-in-auto-mode).

### Choose a sandbox mode

A sandbox mode sets how often Claude Code asks you to approve sandboxed commands. Both sandbox modes apply the same limits.

The following table shows what each sandbox mode does and when to pick it:

| Mode (label in `/sandbox`) | What happens | Pick it when |
| - | - | - |
| **Sandbox commands, with regular permissions** | Claude Code asks for approval as your permission rules and permission mode say. | You want to keep reviewing commands. |
| **Sandbox commands, with auto-allow** | Claude Code approves most sandboxed Bash commands for you, so you see fewer prompts. | You want fewer prompts. |

Regular permissions is [the default](/docs/en/settings-reference#sandbox-autoallowbashifsandboxed). With auto-allow, [some commands can still prompt](/docs/en/sandbox-reference#commands-auto-allow-can-still-ask-about), such as ones that match an [ask rule](/docs/en/permissions) like `Bash(git push *)`.

Auto-allow is a sandbox mode. [Auto mode](/docs/en/permission-modes) is a permission mode in which a [classifier](/docs/en/permission-modes#how-the-classifier-evaluates-actions) reviews Claude's actions. In Claude Code v2.1.345 and later, auto-allow doesn't approve commands in auto mode. On earlier versions, commands that auto-allow approves can skip that classifier. If every command prompts you in auto mode, see [How permissions interact with sandboxing](/docs/en/permissions#how-permissions-interact-with-sandboxing).

> [!WARNING]
>
> With auto-allow, Bash commands can change or delete files with no prompt, in folders that sandboxed commands can write to. A script a command writes there can later run outside the sandbox. For example, Claude can ask to rerun it unsandboxed, or you might run it yourself.

### Turn on sandboxing for one project with `/sandbox`

The `/sandbox` command turns sandboxing on for one project. A project is the folder you started Claude Code in, or the git repository that contains that folder. Claude Code saves the sandbox mode you pick in the project's `.claude/settings.local.json` file.

**1. Open the sandbox panel**

Type `/sandbox` in Claude Code and press Enter.

**2. Pick a sandbox mode**

On the **Mode** tab, press the down arrow to move into the list. Use the arrow keys to reach a sandbox mode, then press Enter.

The check mark shows the sandbox mode in use.

![The Sandbox panel with three tabs: Mode, Overrides, and Config. The Mode tab lists three options: Sandbox commands, with auto-allow; Sandbox commands, with regular permissions, which the cursor points to; and No sandbox, which has a check mark.](https://mintcdn.com/claude-code/sOlfBQ4GetwJV4mg/images/sandbox-mode-tab-light.png?fit=max\&auto=format\&n=sOlfBQ4GetwJV4mg\&q=85\&s=9e66bdb7c00a71ae5b5d04e606b63136)

**3. Read the confirmation**

Claude Code prints a line such as `✓ Sandbox enabled with regular bash permissions`.

![The /sandbox command in the conversation, followed by the line: Sandbox enabled with regular bash permissions.](https://mintcdn.com/claude-code/DEDiQLmRznKLGtmF/images/sandbox-enabled-light.png?fit=max\&auto=format\&n=DEDiQLmRznKLGtmF\&q=85\&s=ffdd9279ad6513890402006703058c42)

#### If `/sandbox` shows only the Dependencies tab

When a program that the sandbox needs is missing, the `/sandbox` panel shows only the **Dependencies** tab. The tab lists each program and marks the missing ones. Install them, then restart Claude Code. If the tab reports Ubuntu's AppArmor restriction, [fix the restriction](/docs/en/sandbox-troubleshooting#apparmor-restriction-stops-bubblewrap).

In this picture from Linux, bubblewrap is missing.

![The Sandbox panel with a single tab, Dependencies. It lists ripgrep as found, bubblewrap as not installed with the hint apt install bubblewrap, and socat and the seccomp filter as installed.](https://mintcdn.com/claude-code/DEDiQLmRznKLGtmF/images/sandbox-dependencies-tab-light.png?fit=max\&auto=format\&n=DEDiQLmRznKLGtmF\&q=85\&s=a04c35d2f6a949b04e34afd0d32ed42e)

### Turn on sandboxing across projects

To turn sandboxing on across projects, add this setting to `~/.claude/settings.json`.

```json theme={null}
{
  "sandbox": {
    "enabled": true
  }
}
```

To use auto-allow, set both `sandbox.enabled` and `sandbox.autoAllowBashIfSandboxed` to `true`. The Bash sandboxing reference explains [which settings file applies](/docs/en/sandbox-reference#settings-files-for-sandbox-settings).

You can ask Claude to make these edits for you.

### Check that sandboxing works

Two commands that the sandbox blocks show whether sandboxing works. Run this check in the Manual [permission mode](/docs/en/permission-modes). Other permission modes can approve Claude's request to rerun a command outside the sandbox, and the rerun can then succeed.

**1. Start Claude Code in the Manual permission mode**

Start Claude Code in a project where sandboxing is on, and switch to the Manual permission mode. Pick a project folder other than your home folder, which the first test command writes to.

**2. Ask Claude to run two commands**

Ask Claude to run these two commands, and approve each one if asked.

```bash theme={null}
touch ~/sandbox-probe
curl --noproxy '*' https://example.com
```

**3. Decline any unsandboxed retry**

If Claude asks to rerun either command unsandboxed, choose the **No** option.

**4. Read the errors**

Claude receives the error text, so ask Claude what each error says. The first command fails with `Read-only file system` on Linux and WSL2, or `Operation not permitted` on macOS. The second fails with `Could not resolve host`.

If the file `~/sandbox-probe` appears, delete it. Then type `/sandbox` to check that sandboxing is on and [the programs it needs](#dependencies-tab) are installed.

### Turn off sandboxing

To turn sandboxing off for the project you're in, run `/sandbox` and select the **No sandbox** option on the **Mode** tab.

The **No sandbox** option can be missing when both of these are true:

* Your administrator turned on the [`allowManagedDomainsOnly`](/docs/en/sandbox-admin-config#repository-settings-under-an-admin-required-sandbox) setting
* You turned sandboxing on in your user settings file, `~/.claude/settings.json`

To bring the option back, remove the `sandbox.enabled` key from your user settings file. Sandboxing then also turns off in other projects that rely on that file.

## Change what sandboxed commands can reach

A sandboxed command can fail when the program it runs needs a folder or host outside the ones the sandbox allows by [default](/docs/en/sandbox-reference#filesystem-isolation). A host is a website or server.

### Allow writes to another folder

To let sandboxed commands write to another folder, add the folder to the `sandbox.filesystem.allowWrite` setting in `~/.claude/settings.json`. A program that keeps a cache or build output outside the folder you started Claude Code in can fail when it first writes there.

> [!WARNING]
>
> Keep any folder you allow off your `$PATH` and away from shell startup files such as `~/.bashrc`. A command could write a program there, and that program could later run outside the sandbox.

On Linux and WSL2, create each folder before you add it, or writes there fail with `Read-only file system`. This `allowWrite` setting allows two folders.

```json theme={null}
{
  "sandbox": {
    "filesystem": {
      "allowWrite": ["~/.cache/my-tool", "/tmp/build"]
    }
  }
}
```

### Allow a website or server

To let sandboxed commands connect to a website or server, allow its host name, such as `example.com`. In the Manual permission mode, a command that tries to connect to a host you haven't allowed can bring up the **Network request outside of sandbox** prompt. The **Yes** option allows that host for the session.

> [!WARNING]
>
> A command can send anything it reads to a host you allow, so avoid broad hosts such as `github.com`.

To allow hosts ahead of time, list them in `sandbox.network.allowedDomains` in `~/.claude/settings.json`. In this example, `example.com` matches only that host, and `*.example.com` matches subdomains such as `www.example.com`.

```json theme={null}
{
  "sandbox": {
    "network": {
      "allowedDomains": ["example.com", "*.example.com"]
    }
  }
}
```

### Block hosts you haven't allowed

By default, your [permission mode decides on hosts you haven't allowed](/docs/en/sandbox-reference#hosts-outside-your-allowed-domains), so a command can reach the network even when you've allowed no hosts. To refuse those hosts with no prompt, set [`sandbox.network.strictAllowlist`](/docs/en/settings-reference#sandbox-network-strictallowlist) to `true` in `~/.claude/settings.json`.

### Deny access to your credentials

Claude Code v2.1.341 and later [hide common credential locations by default](/docs/en/sandbox-reference#credentials-hidden-by-default). Sandboxed commands can read your other credential files and see secrets you exported as environment variables. To limit that access, deny each file, folder, and variable in the [`sandbox.credentials`](/docs/en/settings-reference#sandbox-credentials) setting in `~/.claude/settings.json`.

This `sandbox.credentials` setting denies two credential locations and one variable.

```json theme={null}
{
  "sandbox": {
    "credentials": {
      "files": [
        {"path": "~/.git-credentials", "mode": "deny"},
        {"path": "~/.kube", "mode": "deny"}
      ],
      "envVars": [{"name": "GITHUB_TOKEN", "mode": "deny"}]
    }
  }
}
```

To block Claude's Read tool too, add a [`Read` deny rule](/docs/en/permissions#read-and-edit).

## Control what runs outside the sandbox

Some commands can run outside the sandbox, with no sandbox limits, such as commands you exclude.

### Run a program outside the sandbox

To run a program that fails inside the sandbox, add a pattern for its command to `sandbox.excludedCommands` in `~/.claude/settings.json`. First, try [allowing the folders](#allow-writes-to-another-folder) and [hosts](#network-isolation) that the program needs, because that keeps the command sandboxed.

> [!WARNING]
>
> An excluded command runs with no sandbox limits and goes through your permission rules and permission mode, so it can skip the prompt. Claude can edit a script or Docker Compose file first, then run it unsandboxed. Keep each pattern as narrow as the program allows.

This `excludedCommands` pattern runs `docker compose` commands outside the sandbox. End a pattern with ` *` to match the command with or without arguments.

```json theme={null}
{
  "sandbox": {
    "excludedCommands": ["docker compose *"]
  }
}
```

Some forms of a matching command [can stay sandboxed](/docs/en/settings-reference#sandbox-excludedcommands), such as one chained after another command with `&&`. On Linux and WSL2, Claude Code ignores the list while the [`CLAUDE_CODE_SUBPROCESS_ENV_SCRUB`](/docs/en/env-vars#variables) variable is set to `1`.

### Turn off unsandboxed retries

By default, Claude can ask to retry a command outside the sandbox, such as after the command fails. In the Manual permission mode, you see a prompt. In a terminal, its title includes the word **unsandboxed**. A matching [allow rule](/docs/en/permissions), auto mode's classifier, or `bypassPermissions` mode can approve the request with no prompt.

To keep these retries inside the sandbox, turn on strict sandbox mode with the **Strict sandbox mode** option on the **Overrides** tab of `/sandbox`. Commands you [exclude](#run-commands-outside-the-sandbox-with-excludedcommands) and commands you type [after `!`](/docs/en/interactive-mode#shell-mode-with-prefix) can still run outside it. To set strict sandbox mode in a settings file, set [`sandbox.allowUnsandboxedCommands`](/docs/en/settings-reference#sandbox-allowunsandboxedcommands) to `false` in `~/.claude/settings.json`.

### Require a working sandbox

By default, Claude's commands run unsandboxed when the sandbox fails its [startup check](/docs/en/settings-reference#sandbox-failifunavailable), such as when bubblewrap isn't installed. Type `/status` to see a **Sandbox not running** line with the reason. That line requires Claude Code v2.1.327 or later.

To make Claude Code refuse to start in that case, set [`sandbox.failIfUnavailable`](/docs/en/settings-reference#sandbox-failifunavailable) to `true` in `~/.claude/settings.json`.

## Related resources

These pages cover settings, fixes, and team setup.

* [Bash sandboxing reference](/docs/en/sandbox-reference): default file and network access, what each permission mode does, and where sandbox settings live
* [Troubleshoot Bash sandboxing](/docs/en/sandbox-troubleshooting): fixes for specific error messages
* [Require Bash sandboxing for your organization](/docs/en/sandbox-admin-config): managed settings for teams