# Troubleshoot Bash sandboxing
Source: https://code.claude.com/docs/en/sandbox-troubleshooting

Fix sandboxed commands that fail in Claude Code, including blocked hosts, git errors, and Bash sandboxing startup errors.

With [Bash sandboxing](/docs/en/sandboxing) on, Claude's shell commands run in a sandbox, which limits where they can write and which websites or servers, called hosts, they can reach.

> [!WARNING]
>
> Commands matching a pattern in the [`sandbox.excludedCommands` setting](/docs/en/sandbox-setup#run-commands-outside-the-sandbox-with-excludedcommands) can run unsandboxed, with the same access to files and hosts that you have, so keep patterns narrow.

## Find your error

To read a failed command's error, press `Ctrl+O` to open the [transcript viewer](/docs/en/interactive-mode#transcript-viewer).

The following table links each error or symptom to its fix:

| What you see | Fix |
| :- | :- |
| `CONNECT tunnel failed, response 403`, `Connection blocked by network allowlist`, or a reason from the sandbox network proxy, such as `host is on the deny list` | [Allow the host](#connection-blocked-by-network-allowlist) |
| A sandboxed Git command fails over SSH, or `Permission denied (publickey)` | [Check SSH access](#git-over-ssh-fails) |
| `Network is unreachable`, `Could not resolve host`, or `Operation not permitted` from `ssh`, `dig`, or a database client | [Run the program unsandboxed](#tools-that-ignore-the-proxy) |
| A sandboxed command can't reach a server on localhost | [Fix localhost access](#a-command-fails-to-reach-a-server-on-localhost) |
| `resolved to a loopback address` | [Add the IP address](#hostnames-that-resolve-to-local-addresses) |
| `gh`, `gcloud`, or `terraform` fails TLS verification on macOS | [Run the program unsandboxed](#go-based-clis-fail-tls-verification-on-macos) |
| `aws`, `gcloud`, `az`, or `vault` reports missing credentials, or `No private key found` | [Open the credentials the command needs](#a-command-says-you-arent-logged-in) |
| `gpg: signing failed: No secret key` | [Commit outside the sandbox](#gpg-no-secret-key) |
| `jest` hangs or fails | `watchman` is incompatible with the sandbox. Run `jest --no-watchman` instead. |
| `docker` commands fail | [Run `docker` unsandboxed](#docker-commands-fail) |
| `No usable sandbox!`, `cannot clone: Operation not permitted`, or `unshare: unshare failed: Operation not permitted` | [Fix user namespace errors](#chromium-or-rootless-podman-fails-inside-the-sandbox-on-linux) |
| `Read-only file system`, `Device or resource busy`, or `Operation not permitted` when writing a file | [Fix the write path](#read-only-file-system) |
| `Sandboxed commands can't write through your symlinked home folder` | [Add real paths](#symlinked-home-directory) |
| `unable to unlink old` | [Finish outside Claude Code](#a-git-command-fails-with-unable-to-unlink-old) |
| `could not lock config file .git/config` | [Run the command outside Claude Code](#could-not-lock-config-file) |
| `Unable to create '…/index.lock'` | [Restart at the repository root](#git-index-lock) |
| Empty read-only files appear in your project | [Remove leftover files](#empty-read-only-files) |
| `HEAD`, `objects`, or `refs` renamed or deleted after a sandboxed command ends | [Recreate or rename the entry](#a-folder-named-objects-or-refs-disappears-after-a-command) |
| `/sandbox` shows only the **Dependencies** tab, or `/status` lists `Sandbox not running` | [Fix the reason, then restart](#commands-run-unsandboxed) |
| `Ubuntu's AppArmor restriction on user namespaces stops bubblewrap here`, `setting up uid map: Permission denied`, or `loopback: Failed RTM_NEWADDR: Operation not permitted` | [Fix the AppArmor restriction](#apparmor-restriction-stops-bubblewrap) |
| `apply-seccomp: write /proc/self/setgroups` on Ubuntu | [Replace Ubuntu's AppArmor profile for bubblewrap](#add-an-apparmor-profile-for-bubblewrap) |
| `Can't mount proc on /newroot/proc` | [See the nested sandbox setting](#bubblewrap-fails-to-start-inside-a-container) |
| `sandbox required but unavailable` | [Fix the reason, or use WSL2](#sandbox-required-but-unavailable) |
| `Sandbox is required` | [Fix the reason, then restart](#commands-refused-with-sandbox-is-required) |
| `Sandboxing is disabled for the rest of this session` | [Restart Claude Code](#sandbox-is-enabled-but-failed-to-initialize) |
| `Sandbox settings can't be changed here` or `Sandbox settings are overridden by a higher-priority configuration` | [Find where the keys are set](#sandbox-settings-overridden) |
| `Sandboxing needs WSL2` or `Sandboxing requires WSL2` | [Move to WSL2](#sandboxing-needs-wsl2) |
| `Sandbox settings not changed` | [Fix the JSON or folder](#sandbox-settings-not-changed) |

> [!NOTE]
>
> If your organization [requires Bash sandboxing](/docs/en/sandbox-admin-config#repository-settings-under-an-admin-required-sandbox), save your fixes from this page in `~/.claude/settings.json`. When Bash sandboxing is required, Claude Code can ignore changes saved in a project's `.claude` settings files.
>
> An admin, who edits managed settings, needs to change any setting that [managed settings lock](/docs/en/sandbox-admin-config#keep-developers-from-widening-the-policy).

## Network errors in sandboxed commands

When a sandboxed command can't connect to a host, check whether you [allowed the host](/docs/en/sandbox-setup#network-isolation) and whether the program that the command runs uses the [sandbox network proxy](/docs/en/sandbox-reference#sandbox-network-proxy).

### `response 403` or `Connection blocked by network allowlist`

A sandboxed command's request fails with `CONNECT tunnel failed, response 403`.

**What to do:**

1. [Add the host](/docs/en/sandbox-setup#network-isolation) to the [`sandbox.network.allowedDomains` list](/docs/en/settings-reference#sandbox-network-alloweddomains).
2. If the request still fails, ask Claude why the [sandbox network proxy](/docs/en/sandbox-reference#sandbox-network-proxy) refused the host.

This table shows fixes for reasons the proxy can give:

| Reason | Fix |
| :- | :- |
| `host is on the deny list` | Remove the host from the [`sandbox.network.deniedDomains` list](/docs/en/settings-reference#sandbox-network-denieddomains) or remove the `WebFetch(domain:...)` deny rule for the host |
| `not in this command's allowed_domains` | In the auto permission mode, ask Claude to [rerun the command with the host in the command's `allowed_domains` parameter](/docs/en/sandbox-reference#per-command-allowed-domains-in-auto-mode) |
| `only managed settings can add it` | An admin needs to add the host to managed settings |
| `For AWS STS and IAM the sandbox signs only GetCallerIdentity, because other calls can return credentials it cannot mask` | To allow [other STS and IAM calls](/docs/en/settings-reference#sandbox-credentials-awspairs), add the STS or IAM host named in the message to the `injectHosts` list on the access key ID's [`sandbox.credentials.envVars` entry](/docs/en/settings-reference#sandbox-credentials-envvars). The list replaces the default of every allowed host, so include the other hosts the access key needs, such as `*.amazonaws.com`. If managed settings mask the access key ID, an admin needs to add the host |

### Sandboxed Git commands fail over SSH

**What to do:** make the following checks:

* **Git host**: add the host to the [`sandbox.network.allowedDomains` list](/docs/en/settings-reference#sandbox-network-alloweddomains) with no port. An entry such as `github.com:443` excludes port 22. If your Bitbucket Cloud remote uses `ssh.bitbucket.org`, add that host too, because an entry for `bitbucket.org` doesn't cover it.
* **Corporate proxy**: confirm that your corporate proxy permits port 22.
* **SSH key**: Claude Code v2.1.341 and later hide most of the `~/.ssh` folder by default, so add your key file and any `~/.ssh/config` file to the [`sandbox.filesystem.allowRead` list](/docs/en/settings-reference#sandbox-filesystem-allowread) in `~/.claude/settings.json`. Any sandboxed command can then read that key. Then check your [`sandbox.credentials`](/docs/en/sandbox-setup#protect-credentials) and [`sandbox.filesystem.denyRead`](/docs/en/settings-reference#sandbox-filesystem-denyread) entries to confirm that your SSH key file is readable.
* **SSH agent**: use a key file, because the SSH agent's socket is blocked by default.

If Git still fails after these checks, remove those `allowRead` entries and use one of these fixes:

* **HTTPS remote**: switch to an HTTPS remote in a terminal outside Claude Code.
* **Unsandboxed Git commands**: add `git fetch *`, `git pull *`, and `git push *` to the [`sandbox.excludedCommands` list](/docs/en/sandbox-setup#run-commands-outside-the-sandbox-with-excludedcommands). Excluded Git commands can reach any host. Have Claude omit `cd` and `git -C` from these commands, because either one can keep them sandboxed.

### A database client, `ssh`, or `dig` can't reach an allowed host

Programs such as plain `ssh`, `dig`, and most database drivers ignore the [sandbox network proxy](/docs/en/sandbox-reference#sandbox-network-proxy). Connections from these programs to allowed hosts fail with errors such as `Network is unreachable`, `Could not resolve host`, or `Operation not permitted`.

**What to do:** add a pattern that matches the command to the [`sandbox.excludedCommands` list](/docs/en/sandbox-setup#run-commands-outside-the-sandbox-with-excludedcommands).

### A sandboxed command can't reach a server on localhost

**What to do:** macOS has one fix, and Linux and WSL2 have another:

* **macOS**: set the [`sandbox.network.allowLocalBinding` setting](/docs/en/settings-reference#sandbox-network-allowlocalbinding) to `true`. This setting opens every localhost port to sandboxed commands.
* **Linux and WSL2**: add a pattern for the command to the [`sandbox.excludedCommands` list](/docs/en/sandbox-setup#run-commands-outside-the-sandbox-with-excludedcommands). Each sandboxed command gets a localhost separate from your computer's.

### `resolved to a loopback address`

The [sandbox network proxy](/docs/en/sandbox-reference#sandbox-network-proxy) refused an allowed hostname that points to your own computer.

**What to do:** add the hostname's IP address and port beside the hostname in the [`sandbox.network.allowedDomains` list](/docs/en/settings-reference#sandbox-network-alloweddomains), such as `["myapp.test:3000", "127.0.0.1:3000"]`.

## Programs that fail in sandboxed commands

Some programs, such as `gh`, `docker`, and Chromium, need access that Bash sandboxing blocks by default.

### `gh`, `gcloud`, or `terraform` fails TLS verification on macOS

On macOS, programs such as `gh`, `gcloud`, and `terraform` can fail TLS verification. By default, Bash sandboxing blocks access to the macOS service that verifies TLS certificates.

**What to do:** add a pattern such as `gh *` to the [`sandbox.excludedCommands` list](/docs/en/sandbox-setup#run-commands-outside-the-sandbox-with-excludedcommands), so the program runs unsandboxed. If you use a custom TLS proxy and certificate authority, see the [`sandbox.enableWeakerNetworkIsolation` setting](/docs/en/settings-reference#sandbox-enableweakernetworkisolation). That setting can let data leave through that service.

### A command says you aren't logged in

Commands such as `aws`, `gcloud`, `az`, and `vault` can report missing credentials inside the sandbox while you're logged in. The sandbox [hides their saved credentials by default](/docs/en/sandbox-reference#credentials-hidden-by-default), so logging in again doesn't help. On macOS, `gcloud` can fail with `gcloud failed to load` for the same reason.

**What to do:** for commands such as `aws` and `vault`, add [the tool's location](/docs/en/sandbox-reference#credentials-hidden-by-default) to [`filesystem.allowRead`](/docs/en/settings-reference#sandbox-filesystem-allowread) in your user settings, which lets any sandboxed command read it. If your organization [restricts `allowRead` to managed settings](/docs/en/settings-reference#sandbox-filesystem-allowmanagedreadpathsonly), ask your administrator.

These cases need an extra step or a different one:

* **`gcloud` and `az`**: add the commands you need, such as `gcloud projects list` or `az account show`, to [`excludedCommands`](/docs/en/sandbox-setup#run-commands-outside-the-sandbox-with-excludedcommands), which runs them with your full access. Don't allow writes to `~/.config/gcloud` or `~/.azure`, because a sandboxed command could leave code there that the tool later runs outside the sandbox.
* **AWS profiles that assume a role or use SSO**: also create `~/.aws/cli/cache` and add it to [`filesystem.allowWrite`](/docs/en/settings-reference#sandbox-filesystem-allowwrite). For SSO, add `~/.aws/sso/cache` too. Any sandboxed command can then replace the cached credentials, or leave a symlink there that later makes `aws` write a file outside the sandbox.
* **Commits signed with an SSH key file**: these fail with the message `No private key found`. Add the private key file to `filesystem.allowRead`.

You can also add a command to [`excludedCommands`](/docs/en/sandbox-setup#run-commands-outside-the-sandbox-with-excludedcommands) to run it outside the sandbox. An `aws` command with `--profile` or an `AWS_PROFILE=` prefix stays sandboxed under an `aws *` pattern, so use `allowRead` and `allowWrite` for it.

> [!WARNING]
>
> Run login commands outside the sandbox. On Linux and WSL2, a file that a sandboxed command writes into a [hidden folder](/docs/en/sandbox-reference#credentials-hidden-by-default) can be discarded without an error.
>
> On Linux and WSL2, if a Git repository tracks files in a hidden folder, sandboxed `git` shows them as deleted, and `git commit -a` can commit the deletion.

### A GPG-signed commit fails with `No secret key`

GPG-signed commits can fail with `gpg: signing failed: No secret key` because `~/.gnupg` is [hidden by default](/docs/en/sandbox-reference#credentials-hidden-by-default).

**What to do:** make the commit outside the sandbox: run `git commit` in your own terminal, or approve an [unsandboxed retry](/docs/en/sandbox-setup#the-unsandboxed-retry-escape-hatch) if Claude offers one.

### `docker` commands fail

**What to do:** add a pattern that matches only the `docker` commands you need, such as `docker compose *`, to the [`sandbox.excludedCommands` list](/docs/en/sandbox-setup#run-commands-outside-the-sandbox-with-excludedcommands), so they run unsandboxed. Have Claude omit `cd` from these commands, because `cd` [can keep the command sandboxed](/docs/en/settings-reference#sandbox-excludedcommands).

### Chromium or rootless Podman fails on Linux

On Linux and WSL2, programs that create user namespaces, such as Chromium and rootless Podman, can fail in a sandboxed command.

**What to do:** each of these errors has a different fix:

| Error | Fix |
| :- | :- |
| Chromium: `No usable sandbox!` | Pass the `--no-sandbox` flag, which turns off Chromium's sandbox for web content |
| Podman: `cannot clone: Operation not permitted` | Add a pattern that matches only the Podman commands you need, such as `podman build *`, to the [`sandbox.excludedCommands` list](/docs/en/sandbox-setup#run-commands-outside-the-sandbox-with-excludedcommands) |
| `unshare: unshare failed: Operation not permitted` | See the [`sandbox.allowNestedUserNamespaces` setting](/docs/en/settings-reference#sandbox-allownestedusernamespaces). That setting can let code escape the sandbox |

## Git and file errors in sandboxed commands

With Bash sandboxing on, a sandboxed command can fail when it writes outside the [writable folders](/docs/en/sandbox-reference#filesystem-isolation), or to a [protected path](/docs/en/sandbox-reference#protected-paths) such as `.git/config`.

### `Read-only file system`, `Device or resource busy`, or `Operation not permitted` when writing a file

**What to do:** find the path that the command tried to write to. These fixes cover a hidden credential folder, another folder outside the writable folders, and a protected path:

* **A [hidden credential folder](/docs/en/sandbox-reference#credentials-hidden-by-default), such as `~/.aws`**: run the command outside Claude Code.
* **Another folder outside the writable folders**: add the folder to the [`sandbox.filesystem.allowWrite` list](/docs/en/sandbox-setup#allow-writes-to-another-folder). On Linux and WSL2, make sure the folder exists.
* **A [protected path](/docs/en/sandbox-reference#protected-paths)**: edit that file outside Claude Code.

### Writes to an allowed path fail when your home directory is behind a symlink

If the path to your home directory goes through a symlink, sandboxed commands can't write to `~/` paths that you allow with [`allowWrite`](/docs/en/settings-reference#sandbox-filesystem-allowwrite), [`permissions.additionalDirectories`](/docs/en/settings-reference#permissions-additionaldirectories), or an [`Edit` rule](/docs/en/permissions#read-and-edit). On Claude Code v2.1.341 or later, the CLI warns `Sandboxed commands can't write through your symlinked home folder`. To list the affected paths, run `/status` in a CLI session.

To allow the writes, keep your `~/` allow and deny entries and add their real paths. If an administrator manages your sandbox settings, ask them to follow these steps. Update the deny entries before the allowed paths:

1. In your shell, run `cd ~ && /bin/pwd -P` to find your home directory's real path, such as `/data/you`.
2. For each deny entry that matches, contains, or is inside an allowed path, add that entry's real path beside it. Otherwise the sandbox may not enforce the entry. Check [`denyRead`](/docs/en/settings-reference#sandbox-filesystem-denyread), [`denyWrite`](/docs/en/settings-reference#sandbox-filesystem-denywrite), [`credentials.files`](/docs/en/settings-reference#sandbox-credentials-files), and the `Read` and `Edit` deny rules in each [settings file](/docs/en/settings). In a permission rule, start the real path with `//`, as in `Read(//data/you/work/secrets/**)`.
3. Add the real path of each allowed `~/` path. For example, add `/data/you/work` beside `~/work` in `allowWrite`, or `Edit(//data/you/work/**)` beside `Edit(~/work/**)`. Do the same for [`allowRead`](/docs/en/settings-reference#sandbox-filesystem-allowread) entries inside those paths.

### `unable to unlink old`

During a merge or checkout, Bash sandboxing blocked Git from replacing a file, such as a file at a [protected path](/docs/en/sandbox-reference#protected-paths). Git can print `unable to unlink old`, switch branches, and leave the blocked file unchanged.

**What to do:** open a terminal outside Claude Code and follow these steps:

1. Check `git status` for partially updated files.
2. Check `git stash list` for stashed changes.
3. Finish the merge or checkout in the same terminal.

### `could not lock config file .git/config`

Git commands such as `git config` and `git remote add` write to `.git/config`, which is a [protected path](/docs/en/sandbox-reference#protected-paths).

**What to do:** run these Git commands in a terminal outside Claude Code.

### `Unable to create '…/index.lock'`

If you started Claude Code in a subfolder of a Git repository, the repository's `.git` folder can be outside the writable folders.

**What to do:** restart Claude Code at the root of the repository or worktree.

### Empty read-only files appear in your project

On Linux and WSL2, while a sandboxed command runs, you can see 0-byte read-only placeholder files at denied paths where no file existed yet, such as a [protected path](/docs/en/sandbox-reference#protected-paths).

A placeholder can stay behind, such as when you [move the session to the background](/docs/en/agent-view#send-the-session-to-the-background) while a sandboxed background command is still running. Until you delete a leftover placeholder, creating a file or folder with the same name can fail, even in a later session.

**What to do:** if placeholder files remain after the command ends, follow these steps:

1. Run `claude doctor` in the folder where the session started.
2. Follow the [steps to remove these sandbox mask files](/docs/en/errors#stale-sandbox-mask-files-left-by-a-killed-session).

### `HEAD`, `objects`, or `refs` renamed or deleted after a sandboxed command ends

After a sandboxed command ends, Claude Code can rename or delete a new `HEAD`, `objects`, or `refs` entry, including one you created. These entries can make a folder look like a bare git repository.

**What to do:** these fixes cover each kind of entry:

* **File, link, or empty folder**: close Claude Code sessions in the folder that held the entry, then recreate the deleted entry. Use the same fix for a new `.git` file or empty `.git` folder, which Claude Code can also delete.
* **`objects` or `refs` folder with contents**: the folder can be renamed to `<name>.claude-sandbox-quarantine-<hex>`, contents intact. Close Claude Code sessions in the parent folder, move the `HEAD` file or symlink out of the parent folder, and rename the quarantined folder to `<name>`.

To keep a new `objects` or `refs` folder, start Claude Code sessions with no `HEAD` file or symlink beside the folder, and leave something in the folder.

## Bash sandboxing startup and mid-session errors

Bash sandboxing can fail when Claude Code starts, or stop working later in a session. On Linux and WSL2, [install the `bubblewrap` and `socat` packages](/docs/en/sandbox-setup#set-up-linux-and-wsl2) before you try the fixes in this section.

### Commands run unsandboxed with Bash sandboxing on

`/sandbox` shows only the **Dependencies** tab, or `/status` lists `Sandbox not running`. Either means Bash sandboxing failed to start, and Claude's shell commands can run unsandboxed.

**What to do:** fix the reason for the failure that `/sandbox` or `/status` shows, then restart Claude Code.

### `Ubuntu's AppArmor restriction on user namespaces stops bubblewrap here`

Ubuntu's AppArmor restriction on user namespaces is on if `sysctl kernel.apparmor_restrict_unprivileged_userns` returns `1`. With that restriction on, bubblewrap can also print `setting up uid map: Permission denied` or `loopback: Failed RTM_NEWADDR: Operation not permitted`. While the restriction stops bubblewrap, Claude's shell commands run unsandboxed unless the [`sandbox.failIfUnavailable` setting](/docs/en/settings-reference#sandbox-failifunavailable) is on.

**What to do:**

1. [Add an AppArmor profile](#add-an-apparmor-profile-for-bubblewrap). Skip this step if your managed settings set [`sandbox.bwrapPath`](/docs/en/settings-reference#sandbox-bwrappath) to a path other than `/usr/bin/bwrap`.
2. If the restriction still stops bubblewrap, run `sudo sysctl -w kernel.apparmor_restrict_unprivileged_userns=0` and restart Claude Code. That command disables the restriction for every program until you restart your computer.

#### Add an AppArmor profile for bubblewrap

On Ubuntu, add an AppArmor profile if AppArmor stops [bubblewrap](/docs/en/sandbox-setup#set-up-linux-and-wsl2) or if sandboxed commands fail with `apply-seccomp: write /proc/self/setgroups`. Until you remove the profile that you add, programs other than Claude Code can also use bubblewrap to bypass Ubuntu's security restriction on user namespaces.

Run this command in a terminal to create an AppArmor profile that allows user namespaces for `/usr/bin/bwrap`:

```bash theme={null}
sudo tee /etc/apparmor.d/bwrap > /dev/null <<'EOF'
abi <abi/4.0>,
include <tunables/global>

profile bwrap /usr/bin/bwrap flags=(unconfined) {
  userns,
  include if exists <local/bwrap>
}
EOF
```

If Ubuntu's `/etc/apparmor.d/bwrap-userns-restrict` profile exists, as it does on Ubuntu 26.04, also disable it so that it can't override yours:

```bash theme={null}
sudo ln -s /etc/apparmor.d/bwrap-userns-restrict /etc/apparmor.d/disable/
```

To load your profile, run `sudo systemctl reload apparmor` and restart Claude Code. If the restriction still stops bubblewrap, [lift it with `sysctl`](#apparmor-restriction-stops-bubblewrap).

To remove your profile later and re-enable Ubuntu's if you disabled it, run `sudo rm -f /etc/apparmor.d/bwrap /etc/apparmor.d/disable/bwrap-userns-restrict` and restart your computer.

### `Can't mount proc on /newroot/proc`

When Claude Code runs in an unprivileged container, bubblewrap can print `Can't mount proc on /newroot/proc`.

**What to do:** see the [`sandbox.enableWeakerNestedSandbox` setting](/docs/en/settings-reference#sandbox-enableweakernestedsandbox). That setting exposes process information that the sandbox would otherwise hide.

### `sandbox required but unavailable`

Claude Code exits at startup because Bash sandboxing can't start in a session that requires it, such as a session with the [`sandbox.failIfUnavailable` setting](/docs/en/settings-reference#sandbox-failifunavailable) on.

**What to do:** fix the reason that the error message gives, such as a missing `bubblewrap` or `socat` package. On native Windows or [WSL1](#sandboxing-needs-wsl2), [run Claude Code in WSL2](/docs/en/setup#install-in-wsl).

### Commands refused with `Sandbox is required`

Bash sandboxing failed in a session that requires it, such as a session with the [`sandbox.failIfUnavailable` setting](/docs/en/settings-reference#sandbox-failifunavailable) on.

**What to do:** fix the reason that follows `but failed to initialize:` or `stopped being available in this session:` in the error message. Then restart Claude Code.

### `Sandboxing is disabled for the rest of this session`

Bash sandboxing failed to initialize, so Claude Code refused the command Claude tried to run and turned sandboxing off. Claude's later commands in this session run unsandboxed.

**What to do:** restart Claude Code to retry Bash sandboxing. To have Claude Code refuse sandboxed commands instead of running them unsandboxed the next time Bash sandboxing fails, turn on the [`sandbox.failIfUnavailable` setting](/docs/en/settings-reference#sandbox-failifunavailable).

## `/sandbox` command errors

The `/sandbox` command can fail to save a change to your Bash sandboxing settings.

### `Sandbox settings can't be changed here`

The `/sandbox` command stops with `Sandbox settings can't be changed here` because one of these keys is set in managed settings or with the `--settings` flag:

* `sandbox.enabled`
* `sandbox.autoAllowBashIfSandboxed`
* `sandbox.allowUnsandboxedCommands`

**What to do:**

1. Run `/status` and read the **Setting sources** line.
2. Fix the source that the line lists:
   * **`Command line arguments`**: remove those keys from the `--settings` flag, then restart Claude Code.
   * **`Enterprise managed settings`**: an admin needs to change those keys.

### `Sandboxing needs WSL2`

**What to do:** to move your Linux distribution from WSL1 to WSL2, follow these steps:

1. In PowerShell, run `wsl -l -v` to find your distribution's name.
2. Run `wsl --set-version <distribution> 2`.

### `Sandbox settings not changed`

Claude Code failed to save the change you made in `/sandbox` to `.claude/settings.local.json`.

**What to do:** these fixes cover invalid JSON and other reasons that the error message gives:

* **Starts with `Invalid JSON syntax in settings file`**: fix the JSON in that file.
* **Another reason**: restart Claude Code in a folder you can write to, or set the [`sandbox` keys](/docs/en/settings-reference#sandbox-settings) in `~/.claude/settings.json`.

## Next steps

To change your sandbox settings, see these pages:

* [Set up Bash sandboxing](/docs/en/sandbox-setup)
* [Look up sandbox settings](/docs/en/settings-reference#sandbox-settings)