# Bash sandboxing overview
Source: https://code.claude.com/docs/en/sandboxing

Understand what Bash sandboxing is, which commands it limits, how it works with permissions, and whether it fits your work.

Claude runs shell commands on your computer to do things like install packages and run tests. By default, these commands can change any file you can edit and connect to any website or server you can reach.

Bash sandboxing runs Claude's shell commands in a sandbox. A sandbox is a set of limits that your operating system puts on a running program. Sandboxing is off until you [turn it on](/docs/en/sandbox-setup).

> [!WARNING]
>
> Bash sandboxing isn't a security boundary. Anyone who can choose the commands Claude runs, for example through a malicious repository, can get around it. One way is to have Claude rerun a command outside the sandbox. To limit what Claude Code itself can reach, run it in a [container or virtual machine](/docs/en/sandbox-environments).

With sandboxing on, Claude's shell commands have the following access by default:

* **Writing files**: commands can write to the folder you started Claude Code in and to a temporary folder that Claude Code creates. Writes anywhere else, such as directly in your home folder, can fail.
* **Connecting to the network**: Claude Code can ask you before a command connects to a website or server you haven't allowed, such as a package registry.
* **Reading files**: commands can read most of your files, including many credentials. You can [deny access](/docs/en/sandbox-setup#protect-credentials) to specific files.

Bash sandboxing runs on macOS, Linux, and WSL2. On Windows, run Claude Code in [WSL2](/docs/en/setup#install-in-wsl) to use it. To require sandboxing for a team, see [Require Bash sandboxing for your organization](/docs/en/sandbox-admin-config).

## When to use Bash sandboxing

A command that Claude runs can inadvertently do something you didn't intend, such as deleting files in the wrong folder or downloading a script from an unfamiliar website.

Bash sandboxing can catch these mistakes. With sandboxing on, such a command can fail instead of changing files outside the folder you started Claude Code in or connecting to a website you haven't allowed. The limits apply to sandboxed commands whether you approve them yourself or use [auto mode](/docs/en/permission-modes#eliminate-prompts-with-auto-mode).

## Commands that Bash sandboxing covers

Claude acts through [tools](/docs/en/tools-reference), and three of them run shell commands. Sandboxing covers commands from these three tools:

* **Bash**: runs shell commands, such as builds and tests
* **[PowerShell](/docs/en/tools-reference#powershell-tool)**: runs PowerShell commands if you turn on the PowerShell tool
* **[Monitor](/docs/en/tools-reference#monitor-tool)**: runs a command in the background and streams its output to Claude

Programs that Bash, PowerShell, or Monitor commands start run in the sandbox too. [Subagents](/docs/en/sub-agents) use the same sandbox.

### Tools and programs that run outside the sandbox

Claude can also read and change files without a shell command, through built-in tools such as [Read](/docs/en/tools-reference#read-tool-behavior), [Edit](/docs/en/tools-reference#edit-tool-behavior), and [Write](/docs/en/tools-reference#write-tool-behavior). Claude Code runs these tools itself, so the sandbox doesn't limit them. Your [permission rules](/docs/en/permissions#read-and-edit) and [permission mode](/docs/en/permission-modes) decide which files they can read or change. If Claude changes a file with a shell command such as `sed`, that command runs in the sandbox by default.

Command [hooks](/docs/en/hooks) and local [MCP servers](/docs/en/mcp) run outside the sandbox, with the same access you have. The [Bash sandboxing reference](/docs/en/sandbox-reference#what-runs-outside-the-sandbox) lists more programs and commands that run outside the sandbox, such as commands you exclude.

## How permissions and sandboxing work together

A shell command that Claude wants to run goes through permissions first, then sandboxing:

1. **Permissions decide whether the command runs.** Claude Code checks your [permission rules](/docs/en/permissions) and your [permission mode](/docs/en/permission-modes). In the Manual permission mode, Claude Code can ask you to approve the command. In [auto mode](/docs/en/permission-modes#eliminate-prompts-with-auto-mode), Claude Code can approve commands without asking you.
2. **Sandboxing limits the command while it runs.** By default, the operating system allows or blocks the command's file writes. A blocked write fails with an error. Claude Code also checks the websites and servers the command connects to.

For example, you start Claude Code in a folder named `~/my-app` and use the Manual permission mode. Claude asks to run two `touch` commands, which create empty files. You approve both.

The following table shows what happens with sandboxing off and on:

| Command Claude runs | Sandboxing off | Sandboxing on |
| :- | :- | :- |
| `touch notes.txt` | Creates the file in `~/my-app` | Creates the file in `~/my-app` |
| `touch ~/notes.txt` | Creates the file in your home folder | Fails with `Read-only file system` on Linux and WSL2, or `Operation not permitted` on macOS |

Both commands passed the permission check. The sandbox blocked `touch ~/notes.txt` because your home folder is outside the folders that sandboxed commands can write to. In auto mode, the sandbox blocks the same write, and Claude can then rerun the command outside the sandbox without asking you.

With sandboxing on, your permissions also decide whether a command can leave the sandbox or connect to a website or server you haven't allowed:

* **Running a command outside the sandbox**: Claude can ask for this, such as after a command fails. In the Manual permission mode, you see a prompt. In a terminal, its title includes the word **unsandboxed**. Auto mode, `bypassPermissions` mode, or a matching [allow rule](/docs/en/permissions) can approve the request with no prompt.
* **Connecting to a website or server you haven't allowed**: in the Manual permission mode, Claude Code asks you by default. In `bypassPermissions` mode, the command can connect with no prompt. The Bash sandboxing reference shows [what each permission mode does](/docs/en/sandbox-reference#hosts-outside-your-allowed-domains).

You can also turn on [auto-allow](/docs/en/sandbox-setup#sandbox-modes), a sandbox mode that approves most sandboxed Bash commands for you, so you see fewer permission prompts.

## Start using Bash sandboxing

To turn on Bash sandboxing, run `/sandbox` in Claude Code and choose a sandbox mode. On Linux and WSL2, install two packages first. [Set up Bash sandboxing](/docs/en/sandbox-setup) walks through both steps, then shows how to allow the folders, websites, and programs your work needs.

If a command fails after you turn on sandboxing, look up its error message in [Troubleshoot Bash sandboxing](/docs/en/sandbox-troubleshooting). That page also has the [AppArmor profile for Ubuntu](/docs/en/sandbox-troubleshooting#add-an-apparmor-profile-for-bubblewrap). For default access and what each permission mode does, see the [Bash sandboxing reference](/docs/en/sandbox-reference).