# Security
Source: https://code.claude.com/docs/en/security

Learn about Claude Code's security safeguards and best practices for safe usage.

## How we approach security

### Security foundation

Your code's security is paramount. Claude Code is built with security at its core, developed according to Anthropic's comprehensive security program. Learn more and access resources (SOC 2 Type 2 report, ISO 27001 certificate, etc.) at [Anthropic Trust Center](https://trust.anthropic.com).

### Permission-based architecture

A session's permission mode sets which actions Claude can take without asking you first. Auto mode is the built-in starting permission mode for interactive terminal and VS Code sessions. [Which mode a session starts in](/docs/en/permission-modes#which-mode-a-session-starts-in) covers earlier versions, other surfaces, and the settings that change the starting permission mode.

* **Auto mode**: A separate classifier model reviews actions instead of you and blocks the ones it judges unsafe. [How the classifier evaluates actions](/docs/en/permission-modes#how-the-classifier-evaluates-actions) lists which actions Claude Code approves outright, which it sends to the classifier, and which Claude Code still asks you about. Your explicit ask and deny rules still apply, and your organization can [turn auto mode off](/docs/en/permission-modes#eliminate-prompts-with-auto-mode)
* **Manual mode**: Claude Code starts with read-only permissions. When it needs to edit files, run tests, or execute commands, it asks you first, and you choose whether to approve the action once or allow it from then on. It runs a built-in set of [read-only commands](/docs/en/permissions#read-only-commands) such as `ls`, `cat`, and `git status` without asking

You and your organization configure these permissions directly. For detailed permission configuration, see [Permissions](/docs/en/permissions).

### Built-in protections

To mitigate risks in agentic systems:

* **Sandboxed Bash tool**: [Sandbox](/docs/en/sandboxing) Bash commands with filesystem and network isolation. Configure with `/sandbox`
* **Working directory boundary**: In Manual mode, Claude Code asks you before its file tools read or write outside the folder where it was started and its subfolders. It reads and writes some of its own files, such as auto memory files, without asking. The boundary is a permission prompt, so a Bash command you approve can still write anywhere your user account can
  * To read a folder without the prompt, add it as an [additional directory](/docs/en/permissions#working-directories)
  * To restrict Bash commands at the operating system level, turn on [sandboxing](/docs/en/sandboxing#filesystem-isolation)
* **Prompt fatigue mitigation**: Support for allowlisting frequently used safe commands per-user, per-codebase, or per-organization
* **Accept Edits mode**: Auto-approves file edits and a fixed set of filesystem Bash commands like `mkdir`, `touch`, `rm`, `mv`, `cp`, and `sed` for paths in the working directory. On your computer, other Bash commands that aren't read-only and out-of-scope paths still prompt. For a cloud session, see [permission modes](/docs/en/permission-modes#switch-permission-modes)

### User responsibility

You're responsible for reviewing proposed code and commands for safety before approval.

## Protect against prompt injection

Prompt injection is a technique where an attacker attempts to override or manipulate an AI assistant's instructions by inserting malicious text. Claude Code includes several safeguards against these attacks:

### Core protections

* **Permission system**: In Manual mode, sensitive operations require explicit approval
* **Network command approval**: In Manual mode, commands such as `curl` and `wget` prompt you by default, so you can approve once or add an allow rule like `Bash(curl *)`. To stop Claude from running them, add them to [`permissions.deny`](/docs/en/permissions#tool-specific-permission-rules). A deny rule matches the command [as written](/docs/en/permissions#bash-rule-limits); for network enforcement that doesn't depend on the command text, see [sandbox network isolation](/docs/en/sandboxing#network-isolation)

### Privacy safeguards

We have implemented several safeguards to protect your data, including:

* Limited retention periods for sensitive information (see the [Privacy Center](https://privacy.anthropic.com/en/articles/10023548-how-long-do-you-store-my-data) to learn more)
* Restricted access to user session data
* User control over data training preferences. Consumer users can change their [privacy settings](https://claude.ai/settings/privacy) at any time.

For full details, please review our [Commercial Terms of Service](https://www.anthropic.com/legal/commercial-terms) (for Team, Enterprise, and API users) or [Consumer Terms](https://www.anthropic.com/legal/consumer-terms) (for Free, Pro, Max, and Ultra users) and [Privacy Policy](https://www.anthropic.com/legal/privacy).

### Additional safeguards

* **Network request approval**: In Manual mode, most tools that make network requests require user approval by default
* **Web page summaries**: For most WebFetch fetches, a separate model call reads the page, and Claude receives that call's answer instead of the raw page. See [WebFetch tool behavior](/docs/en/tools-reference#webfetch-tool-behavior)
* **Trust verification**: In an interactive session, Claude Code shows the workspace trust dialog when you start it in a folder you haven't trusted. Servers in a project's `.mcp.json` have their own approval prompt, and [Project scope](/docs/en/mcp#project-scope) lists the sessions that skip it
  * Note: A `-p` session shows neither prompt. [What runs before you trust a folder](/docs/en/permissions#what-runs-before-you-trust-a-folder) lists what a repository's files can run there
  * Note: When you start Claude Code directly in your home directory, trust acceptance is held for the current session only and is not written to disk, so the prompt reappears on each launch. There is no setting to persist it. Start Claude Code from a project subdirectory instead, where trust acceptance is saved per directory
* **Prompts for commands Claude Code can't analyze**: In Manual mode, Claude Code asks before running a Bash command it can't fully analyze. An allow rule for part of a command, such as `Bash(git *)`, doesn't skip that prompt. [Sandboxed commands](/docs/en/permissions#how-permissions-interact-with-sandboxing) in [auto-allow mode](/docs/en/sandbox-setup#auto-allow-mode) can run without it
* **Fail-closed matching**: In Manual mode, unmatched commands require approval by default
* **Secure credential storage**: API keys and tokens are stored in the macOS Keychain when available. On Linux they're stored in a file with mode `0600`, and on Windows in a file that inherits the access controls of your user profile directory. See [Credential Management](/docs/en/authentication#credential-management)

> [!WARNING]
>
> **Windows WebDAV security risk**: When running Claude Code on Windows, we recommend against enabling WebDAV or allowing Claude Code to access paths such as `\\*` that may contain WebDAV subdirectories. [WebDAV has been deprecated by Microsoft](https://learn.microsoft.com/en-us/windows/whats-new/deprecated-features#:~:text=The%20Webclient%20\(WebDAV\)%20service%20is%20deprecated) due to security risks. Enabling WebDAV may allow Claude Code to trigger network requests to remote hosts, bypassing the permission system.

**Best practices for working with untrusted content**:

1. Review suggested commands before approval
2. Avoid piping untrusted content directly to Claude
3. Verify proposed changes to critical files
4. Use virtual machines (VMs) to run scripts and make tool calls, especially when interacting with external web services
5. Report suspicious behavior with `/feedback`

> [!WARNING]
>
> While these protections significantly reduce risk, no system is completely
> immune to all attacks. Always maintain good security practices when working
> with any AI tool.

## MCP security

You can connect Claude Code to Model Context Protocol (MCP) servers. Project-scoped servers are defined in `.mcp.json`, which you can check into source control. Servers at [other scopes](/docs/en/mcp#mcp-installation-scopes) and [claude.ai connectors](/docs/en/mcp#how-connectors-reach-claude-code) are configured outside the repository, and plugins can add servers too, so reviewing `.mcp.json` doesn't show every server a session can load. To restrict which servers run in your organization, see [Managed MCP configuration](/docs/en/managed-mcp).

We encourage either writing your own MCP servers or using MCP servers from providers that you trust. You are able to configure Claude Code permissions for MCP servers. Anthropic reviews connectors against its [listing criteria](https://claude.com/docs/connectors/building/review-criteria) before adding them to the [Anthropic Directory](https://claude.ai/directory), but does not security-audit or manage any MCP server.

## IDE security

See [The built-in IDE MCP server](/docs/en/vs-code-settings#the-built-in-ide-mcp-server) for more information on running Claude Code in an IDE.

## Cloud execution security

When you use [cloud sessions](/docs/en/claude-code-on-the-web), additional security controls are in place. By default, a session runs its shell commands and file edits in an isolated, Anthropic-managed VM. Sessions your organization routes to a [self-hosted environment](/docs/en/self-hosted-environments) run on your own infrastructure, where isolation, network egress, and git credentials are your deployment's responsibility. In Anthropic-hosted environments:

* **Network access controls**: The session VM's network access is limited by default and can be configured to be disabled or allow only specific domains. See [Access levels](/docs/en/cloud-environments#access-levels) for what sessions can reach at every level
* **Credential protection**: GitHub credentials are stored encrypted on Anthropic's servers and never enter the session VM. The VM holds a short-lived credential scoped to that session, and GitHub traffic goes through an [Anthropic proxy](/docs/en/cloud-environments#github-proxy) that attaches the GitHub credential on the server side. See [GitHub authentication options](/docs/en/claude-code-on-the-web#github-authentication-options) for how you grant access
* **Push restrictions**: The [GitHub proxy](/docs/en/cloud-environments#github-proxy) rejects branch deletions and pushes of anything other than a branch, such as a tag. GitHub decides which branches a session can update by applying your repository's branch protection rules and rulesets to the GitHub access you connected. A rule that access can bypass doesn't block a session's push
* **Audit logging**: All operations in cloud sessions are logged for compliance and audit purposes
* **Automatic cleanup**: Session VMs are reclaimed after a period of inactivity
* **Deletion**: You can [delete a session](/docs/en/claude-code-on-the-web#delete-sessions) at any time. See [Cloud execution data flow](/docs/en/data-usage#cloud-execution-data-flow-and-dependencies) for what Anthropic stores for a cloud session

For more details on cloud execution, see [Use Claude Code in the cloud](/docs/en/claude-code-on-the-web).

[Remote Control](/docs/en/remote-control) sessions work differently: the web interface connects to a Claude Code process running on your local machine. All code execution and file access stays local, and session traffic travels through the Anthropic API over TLS; while connected, the session transcript is stored on Anthropic servers to sync the conversation across devices, as described in [Connection and security](/docs/en/remote-control#connection-and-security). No cloud VMs or sandboxing are involved. The connection uses multiple short-lived, narrowly scoped credentials, each limited to a specific purpose and expiring independently, to limit the blast radius of any single compromised credential.

## Security best practices

### Working with sensitive code

* Review all suggested changes before approval
* Use project-specific permission settings for sensitive repositories
* For additional isolation, run the whole Claude Code (local mode) process inside the [sandbox runtime](/docs/en/sandbox-environments#sandbox-runtime) or a [dev container](/docs/en/devcontainer)
* Regularly audit your permission settings with `/permissions`

### Team security

* Use [managed settings](/docs/en/settings#where-settings-live) to enforce organizational standards
* Share approved permission configurations through version control
* Train team members on security best practices
* Monitor Claude Code usage through [OpenTelemetry metrics](/docs/en/monitoring-usage)
* Audit or block settings changes during sessions with [`ConfigChange` hooks](/docs/en/hooks#configchange)

### Reporting security issues

If you discover a security vulnerability in Claude Code:

1. Do not disclose it publicly
2. Report it through our [HackerOne program](https://hackerone.com/4f1f16ba-10d3-4d09-9ecc-c721aad90f24/embedded_submissions/new)
3. Include detailed reproduction steps
4. Allow time for us to address the issue before public disclosure

## Related resources

* [Security guidance plugin](/docs/en/security-guidance): have Claude review and fix vulnerabilities in its own code changes during the session
* [`/security-review`](/docs/en/commands#all-commands): run an on-demand security pass over the changes on your current branch
* [Sandbox environments](/docs/en/sandbox-environments): compare isolation approaches and choose one for your threat model
* [Sandboxing](/docs/en/sandboxing): filesystem and network isolation for Bash commands
* [Permissions](/docs/en/permissions): configure permissions and access controls
* [Monitoring usage](/docs/en/monitoring-usage): track and audit Claude Code activity
* [Development containers](/docs/en/devcontainer): secure, isolated environments
* [Anthropic Trust Center](https://trust.anthropic.com): security certifications and compliance
* [CISO's guide to agentic AI](https://claude.com/blog/ciso-guide-to-agentic-ai): a security leader's framework for assessing agentic AI deployments