# Self-hosted environments
Source: https://code.claude.com/docs/en/self-hosted-environments

Run Claude Code cloud sessions on infrastructure you control: set up a self-hosted environment, deploy runners, and route sessions to your own compute.

> [!NOTE]
>
> Self-hosted environments are in public beta on Team and Enterprise plans and are off by default. See [Availability and limitations](#availability-and-limitations) for the enablement path and what's excluded.

A self-hosted environment executes Claude Code cloud sessions on infrastructure your organization operates. A [cloud session](/docs/en/claude-code-on-the-web) is any session that runs somewhere other than the developer's machine. Developers start them from claude.ai, the mobile and desktop apps, the terminal with [`claude --cloud`](/docs/en/claude-code-on-the-web#from-terminal-to-cloud), and [cloud scheduled tasks](/docs/en/routines). By default, cloud sessions execute on Anthropic's infrastructure.

In a self-hosted environment, those same sessions execute inside your network. The developer experience is otherwise the same apart from the differences in [Availability and limitations](#availability-and-limitations) and the deploy page's [known issues](/docs/en/self-hosted-environments-deploy#known-issues-and-limitations).

* If your team runs Claude Code only on developers' own machines, there's nothing here to configure
* To run Claude Code on your own always-on machine and drive it from other devices, use [Remote Control](/docs/en/remote-control), which is also available on Pro, Max, and Ultra plans
* When you're ready to set up, go straight to the [quickstart](/docs/en/self-hosted-environments-quickstart); to review the security posture first, start with [Deploy to production](/docs/en/self-hosted-environments-deploy)

To learn how self-hosting works and when to choose it, read [How self-hosted environments work](#how-self-hosted-environments-work) and [Why self-host](#why-self-host).

## How self-hosted environments work

Self-hosting has three required parts and a recommended [self-hosted Agent Proxy](/docs/en/self-hosted-agent-proxy):

* **Environment**: a named destination that cloud sessions can be sent to. Your organization creates environments in claude.ai admin settings, and each one groups a set of runners.
* **Runner**: a program running on hosts inside your network. Runners execute the sessions; the idea is the same as a self-hosted CI runner.
* **Session**: one Claude Code task a developer started.
* **Self-hosted Agent Proxy**: a proxy you run in your network that adds saved credentials to sessions' requests. Use one by default, unless [its limits](/docs/en/self-hosted-agent-proxy#limits-of-the-self-hosted-agent-proxy) rule it out. It's in public beta, needs [Claude Tag](/docs/en/self-hosted-agent-proxy-setup#what-setup-needs), and [sends request details to Anthropic](/docs/en/self-hosted-agent-proxy-data).

When a developer starts a cloud session, the session-start UI shows an environment picker listing Anthropic-hosted environments alongside any your organization has created. If they choose yours, Anthropic's control plane places the session on your environment's queue, where a runner claims it, clones the repository the developer chose, and starts a Claude Code process on your host to run it. The runner authenticates to your git host with credentials you configure; [Configure git](/docs/en/self-hosted-environments-deploy#configure-git) covers the options. Sessions reach your internal services from inside your network, and your git host the same way when it's internal; the traffic to Anthropic, queue polling, the session's event stream, and by default model inference, is outbound HTTPS to `api.anthropic.com`, with the short list of further hosts sessions can reach in [Network requirements](/docs/en/self-hosted-environments-deploy#network-requirements). Anthropic never connects into your network.

This diagram shows network paths without a self-hosted Agent Proxy:

![Architecture diagram of a self-hosted environment: your network boundary contains a runner, two Claude Code session processes inside it, and your git host, with api.anthropic.com outside holding queue, session stream, and inference. The runner polls the queue and reaches the git host, each session process opens its own stream, inference, and git connections, and every connection is outbound from your network, with none inbound.](https://mintcdn.com/claude-code/YB7cfQ3GGHWloF2k/images/self-hosted-network-paths.svg?fit=max\&auto=format\&n=YB7cfQ3GGHWloF2k\&q=85\&s=bb83788f86eaf972040adde36f8b4474)

The two Claude Code boxes in the diagram are session processes: one runner executing two sessions at once, up to its configured capacity. A runner serves one [owner](#key-concepts) at a time and locks to that owner when it claims its first session, so checked-out code never mixes between owners; [Runner lifecycle](#runner-lifecycle) covers the rule.

You can start runners yourself and keep them running, or run the [autoscaling orchestrator](/docs/en/self-hosted-environments-configuration#on-demand-runners), a second process you host, which starts runners as sessions queue. Either way, you set the environment up once, and it appears in the picker on every supported surface.

## Availability and limitations

Check these before planning a rollout:

* **Plans**: public beta for Team and Enterprise organizations. Self-hosted environments are off by default; an [Owner](/docs/en/cloud-environments#organization-shared-environments) turns on **Allow self-hosted environments** on the [**Cloud environments** admin page](https://claude.ai/admin-settings/cloud-environments), which requires [cloud sessions](/docs/en/claude-code-on-the-web) to be enabled for the organization.
* **Zero Data Retention and HIPAA**: unavailable for organizations with [Zero Data Retention](/docs/en/zero-data-retention) enabled or with the [HIPAA configuration](/docs/en/hipaa-setup) applied.
* **Model inference**: sessions use the Anthropic API by default. You can configure a runner to [send model requests to Amazon Bedrock or Google Cloud's Agent Platform](/docs/en/self-hosted-environments-configuration#send-model-requests-to-bedrock-or-agent-platform). Session content goes to Anthropic in both cases. On a runner configured this way, [server-managed settings](/docs/en/server-managed-settings) and organization policies from claude.ai don't reach sessions.
* **Surfaces**: sessions started from [claude.ai/code](https://claude.ai/code), the mobile and desktop apps, [cloud scheduled tasks](/docs/en/routines), and the terminal, with [`claude --cloud`](/docs/en/claude-code-on-the-web#from-terminal-to-cloud) or an [`--environment` dispatch](/docs/en/self-hosted-environments-testing#run-the-test-loop), can run in self-hosted environments. [Claude Tag](https://claude.com/docs/claude-tag/overview) sessions can run in them too, but Claude can use [Claude Tag bundles](https://claude.com/docs/claude-tag/concepts/glossary#bundle) in those sessions only through a [self-hosted Agent Proxy](/docs/en/self-hosted-agent-proxy). [Claude Security](/docs/en/claude-security) and [Code Review](/docs/en/code-review) sessions don't route to them yet. Support for those two surfaces follows separately.
* **Repositories**: sessions check out repositories from GitHub or GitHub Enterprise Server. Sessions started with an `--environment` dispatch can also use another git host:
  * **GitHub**: see [GitHub authentication options](/docs/en/claude-code-on-the-web#github-authentication-options).
  * **GitHub Enterprise Server**: see its [network requirements](/docs/en/github-enterprise-server#network-requirements).
  * **Another git host**: see the [requirements for starting a session with `--environment`](/docs/en/self-hosted-environments-deploy#start-a-session-on-a-repository-outside-github).
* **Billing**: sessions in a self-hosted environment consume your organization's Claude Code usage the same way sessions in Anthropic-hosted environments do.
* **Ultrareview**: Claude Code refuses to start [ultrareview](/docs/en/ultrareview#requirements) while the **Allow self-hosted environments** setting is on.

## Why self-host

Most teams are better served by Anthropic-hosted environments, which need no infrastructure to run or maintain. Self-hosting is for teams whose network, tooling, or compliance requirements call for keeping session execution on infrastructure they control. If that's you, plan for the operational ownership it carries: you build and maintain the runner image, operate the fleet, and control its network.

In exchange, self-hosting gives you network access, custom tooling, and compliance control:

* **Network access**: sessions run inside your network and can reach internal services, databases, and registries without exposing them to the public internet
* **Custom tooling**: pre-install compilers, SDKs, and internal CLIs in your runner image so every session starts ready to build
* **Compliance**: repository checkouts and build artifacts stay on infrastructure you control. Session content still goes to `api.anthropic.com`.

## Environments, runners, and sessions

Environments are managed on the **Cloud environments** page in claude.ai admin settings; runners are processes you start and manage on your own infrastructure.

### Key concepts

These terms appear throughout the self-hosted pages:

| Term | What it is |
| :- | :- |
| Environment | A named group of your runners, created in claude.ai settings. Sessions are routed to an environment, not to an individual runner. |
| Environment secret | The single shared credential runners use to authenticate and register with the environment. Shown once at environment creation, labeled **environment key** in the admin UI. |
| Runner | The long-lived process you deploy. A runner registers with the environment, receives a runner token, and polls for sessions. |
| Session | One Claude Code task, started from claude.ai, the mobile app, or another Anthropic surface such as a scheduled task or an agent. Each session runs as a child Claude Code process the runner spawns. |

In API fields, token claims, and metric names, the environment appears as `pool`, and the environment ID is the `pool_id`. The [reference](/docs/en/self-hosted-environments-reference) maps the two spellings, including the deprecated `pool` flag names.

A runner serves one owner at a time. The first session a runner picks up locks the runner to that session's owner, and the runner then runs sessions only for that owner, up to a configured capacity. Who the owner is depends on how the session started:

* **Sessions a user starts**: the owner is that user's account.
* **Claude Tag channel sessions**: Claude runs them with no user account attached, so the owner is the [Claude Tag agent](https://claude.com/docs/claude-tag/concepts/glossary#agent-identity) that started the session. Every channel session that agent starts has the same owner, whoever sent the Slack message, so a runner locked to it serves sessions that different people started when you run it at a `--capacity` above one or with a positive `--drain-grace-sec`.

The minimum fleet size is therefore the number of owners you expect to be active at once, counting users and Claude Tag agents.

### Session lifecycle

When a developer starts a session and selects your environment, Anthropic's control plane places the session on the environment's queue. From there:

1. A runner with free capacity claims the session and holds a lease on it.
2. The runner clones the repository into its working directory and spawns a child Claude Code process.
3. The child streams events back over HTTPS while the runner keeps polling; each poll refreshes the lease and doubles as the heartbeat.
4. If the runner stops polling, its lease lapses after about 60 seconds. The server can then take a few minutes and sometimes longer to requeue the session for another runner.

The runner gives each poll request 10 seconds. When a request times out, is lost, or gets a response the runner can't parse, the runner keeps serving its live sessions and retries after a second or two instead of waiting for the next scheduled poll. For example, an intercepting proxy that answers the poll with its own page produces a response the runner can't parse. Each time another request fails in one of those ways, the runner doubles the gap before the next retry, up to 20 seconds, and shortens the gap whenever the lease is close to expiring.

### Runner lifecycle

The first session a runner picks up locks the runner to that session's owner, and the runner runs up to `--capacity` concurrent sessions for that owner. While the runner has active sessions and hasn't received a shutdown signal or reached its retire time, the runner keeps claiming the locked owner's queued work. What happens once they finish depends on [`--drain-grace-sec`](/docs/en/self-hosted-environments-reference#runner-cli-flags):

* **At the default of `0`**: the runner exits as soon as its active sessions finish, without polling for more, so the orchestrator you deploy it under, such as Kubernetes, can restart it with a fresh disk, ready to serve any owner.
* **At a positive value**: the runner keeps polling the locked owner's queue for that many seconds before exiting.

This lifecycle isolates each owner's checked-out code without requiring the runner to delete disk state between owners.

How your infrastructure stops a runner decides whether you need `--retire-at`. A kill that delivers `SIGTERM` needs no flag: the runner drains as [Shutdown timing](/docs/en/self-hosted-environments-deploy#shutdown-timing) describes, or keeps serving the sessions it already holds when you set [`--defer-shutdown-max-min`](/docs/en/self-hosted-environments-deploy#defer-the-drain-past-the-first-signal). If your infrastructure instead destroys hosts at a known wall-clock time without a signal, or with a grace period too short to drain, such as a sandbox lifetime cap or spot-instance reclamation, pass `--retire-at <epoch-seconds>` set to a few minutes before that time. At the retire time:

1. The runner stops taking new work.
2. The runner releases each active session through the same release path the [`--release-idle-session-min`](/docs/en/self-hosted-environments-reference#runner-cli-flags) flag uses, so the session resumes on a fresh runner when the user sends their next message. When the runner releases each session depends on its state:
   * The runner releases a session that's mid-turn after that turn finishes. It first waits for the session's process to report the turn's end to Anthropic, for no longer than [`SELF_HOSTED_RUNNER_POST_TURN_SETTLE_MS`](/docs/en/self-hosted-environments-reference#environment-variable-only-settings). Before v2.1.280, the runner released the session as soon as the turn finished.
   * When a turn finishes and leaves background tasks running, the runner waits up to 60 seconds for them, then releases the session even if they're still running. If the tasks have finished but the follow-up turn that reads their results hasn't run yet, the runner keeps the session until that turn finishes, and waits no longer than [`SELF_HOSTED_RUNNER_BG_RESULT_GRACE_MS`](/docs/en/self-hosted-environments-reference#environment-variable-only-settings) for that turn to start.
3. The runner exits 0 once all its sessions are released.

A turn that outlives the kill is still lost; [Shutdown timing](/docs/en/self-hosted-environments-deploy#shutdown-timing) covers sizing the margin. Without `--retire-at`, a signal-less host kill is indistinguishable from a crash: the control plane records a lost worker rather than a clean release, and the session requeues to another runner.

### Network paths

The runner and its sessions make several kinds of outbound connection, and no inbound connectivity from Anthropic is required:

* **Control plane**: the runner polls `api.anthropic.com` for work and posts setup-progress and failure events, all outbound HTTPS. Polling doubles as the runner's heartbeat.
* **Git**: the runner clones from and pushes to your git host over HTTPS or SSH, authenticated with credentials your deployment provides. See [Configure git](/docs/en/self-hosted-environments-deploy#configure-git) for the options, including per-session minted credentials. With the [Anthropic git proxy](/docs/en/self-hosted-environments-deploy#use-the-anthropic-git-proxy), git traffic for repositories on github.com goes through `api.anthropic.com` instead.
* **Session child**: the child Claude Code process holds the session's event stream to `api.anthropic.com`, and makes its own outbound calls for model inference and for git commands run during the session. In a session that uses [Anthropic-managed git](/docs/en/self-hosted-environments-deploy#use-the-anthropic-git-proxy), the child opens a WebSocket connection to `api.anthropic.com` that carries github.com traffic from `git` and `gh`.
* **SCM connector**: the optional orchestrator [SCM connector](/docs/en/self-hosted-environments-reference#scm-connector-flags) isn't available, so its tunnel doesn't open. The tunnel is a WebSocket connection to `api.anthropic.com`.

See [Network requirements](/docs/en/self-hosted-environments-deploy#network-requirements) for the full egress list. The [diagram above](#how-self-hosted-environments-work) shows these paths, apart from the optional SCM connector and the Anthropic-managed git connection.

By default, model inference uses the Anthropic API. The control plane delivers the API endpoint to each session, and the session authenticates with an Anthropic-issued, session-scoped OAuth token. To send model requests to your own cloud account instead, see [Send model requests to Bedrock or Agent Platform](/docs/en/self-hosted-environments-configuration#send-model-requests-to-bedrock-or-agent-platform).

Corporate egress proxies are supported. The runner and the optional [autoscaling orchestrator](/docs/en/self-hosted-environments-configuration#on-demand-runners) honor the proxy and mTLS environment variables described in [Network configuration](/docs/en/network-config), such as `HTTPS_PROXY` and `NO_PROXY`; set them in each process's environment. The variables cover control-plane calls, the orchestrator's [SCM connector](/docs/en/self-hosted-environments-reference#scm-connector-flags) WebSocket, and the built-in clone for HTTPS remotes, and sessions inherit them from the runner. Session streaming uses server-sent events over HTTPS, so a proxy in the path must not buffer responses.

* **Proxy authentication**: if your proxy also requires a `Proxy-Authorization` header, the runner can add it to each connection it opens to the proxy; see [Authenticate to an egress proxy](/docs/en/self-hosted-environments-deploy#authenticate-to-an-egress-proxy).
* **Long-lived responses**: if a runner picks up a session but Claude never answers its first message, your proxy may be the cause. See [A session is picked up, but Claude never answers its first message](/docs/en/self-hosted-environments-deploy#when-a-sessions-first-message-is-never-answered).

#### Network paths with a self-hosted Agent Proxy

When you point a runner at a [self-hosted Agent Proxy](/docs/en/self-hosted-agent-proxy), the runner [registers](/docs/en/self-hosted-agent-proxy-deploy#how-runners-register-through-the-agent-proxy) and polls through it by default. Claude Code on that runner sends each session's requests to the Agent Proxy, requests to `api.anthropic.com` included. Apply the [runner egress rule](/docs/en/self-hosted-agent-proxy-setup#apply-the-runner-egress-rule) to each runner, because only that rule stops a session from reaching other hosts directly.

This diagram shows network paths with a self-hosted Agent Proxy:

![Diagram of a self-hosted environment with an Agent Proxy: runners and their sessions send their requests to the proxy, which checks them with Anthropic, forwards API calls to Anthropic, and forwards allowed requests to the hosts that sessions call. An optional orchestrator starts runners and polls Anthropic directly.](https://mintcdn.com/claude-code/YB7cfQ3GGHWloF2k/images/self-hosted-agent-proxy-pieces.svg?fit=max\&auto=format\&n=YB7cfQ3GGHWloF2k\&q=85\&s=9fdd7f88abf431cc9e306eb6ea9058b5)

Check how the self-hosted Agent Proxy works with [Anthropic-managed git](/docs/en/self-hosted-environments-deploy#use-the-anthropic-git-proxy) and with a corporate egress proxy:

* **Anthropic-managed git**: the self-hosted Agent Proxy [relays GitHub traffic](/docs/en/self-hosted-agent-proxy-data#github-traffic-the-proxy-relays) to Anthropic in place of the [session child's WebSocket connection](#network-paths).
* **Corporate egress proxy**: the self-hosted Agent Proxy is separate from your corporate egress proxy. The runner and its sessions connect to the Agent Proxy directly and ignore `HTTPS_PROXY` for it. You can't combine the runner's [`--agent-proxy-url`](/docs/en/self-hosted-environments-reference#runner-cli-flags) flag with `--proxy-authorization-command` or `--proxy-authorization-file`. See [Runner requirements behind the Agent Proxy](/docs/en/self-hosted-agent-proxy-setup#runner-requirements-behind-the-agent-proxy).

## What stays on your infrastructure

Repository checkouts, build artifacts, secrets, and any files a session creates or modifies stay on the machines you provision. The conversation itself, including prompts, responses, and tool results, goes to `api.anthropic.com`, and Anthropic stores the session transcript so you can resume the session from another [supported surface](#availability-and-limitations). When a runner [sends model requests to Amazon Bedrock or Google Cloud's Agent Platform](/docs/en/self-hosted-environments-configuration#send-model-requests-to-bedrock-or-agent-platform), the conversation still goes to `api.anthropic.com` in the session's event stream.

A self-hosted environment moves session execution into your network. The control plane remains Anthropic-hosted: session orchestration, queueing, and the claude.ai interface continue to run on Anthropic's infrastructure.

> [!NOTE]
>
> When sessions go through a [self-hosted Agent Proxy](/docs/en/self-hosted-agent-proxy), Anthropic also receives the proxy's [checks](/docs/en/self-hosted-agent-proxy-data#request-details-in-each-check) and the [GitHub traffic the proxy relays](/docs/en/self-hosted-agent-proxy-data#github-traffic-the-proxy-relays). What it receives can include secrets your sessions send, such as cookies, API keys in headers, and query-string tokens. See [What the self-hosted Agent Proxy sends to Anthropic](/docs/en/self-hosted-agent-proxy-data).

## Get started

The self-hosted environments pages are organized by what you're doing:

* [Quickstart](/docs/en/self-hosted-environments-quickstart): install Claude Code, create an environment, start a runner, and route your first session
* [Deploy to production](/docs/en/self-hosted-environments-deploy): security hardening, network egress, git credentials, Kubernetes and Compose recipes, known issues, and troubleshooting
* [Self-hosted Agent Proxy](/docs/en/self-hosted-agent-proxy): run a proxy in your network that adds credentials from your [Claude Tag bundles](https://claude.com/docs/claude-tag/concepts/glossary#bundle) to sessions' requests
* [Customize sessions](/docs/en/self-hosted-environments-configuration): wrapper scripts for per-session credentials, lifecycle hooks, on-demand runners, MCP servers, and permissions
* [Test end to end](/docs/en/self-hosted-environments-testing): a CI smoke test that verifies a runner image before you promote it
* [Reference](/docs/en/self-hosted-environments-reference): every CLI flag, environment variable, metric, and the health endpoint
* [Verify session identity](/docs/en/self-hosted-environments-identity): validate the session token from your own services before granting access