# Customize sessions in self-hosted environments
Source: https://code.claude.com/docs/en/self-hosted-environments-configuration

Customize self-hosted environment sessions with wrapper scripts for per-session credentials, lifecycle hooks, and on-demand runner spawning.

> [!NOTE]
>
> Self-hosted environments are in public beta on Team and Enterprise plans; an [Owner](/docs/en/cloud-environments#organization-shared-environments) enables them by turning on **Allow self-hosted environments** on the [**Cloud environments** admin page](https://claude.ai/admin-settings/cloud-environments). This page assumes a working runner; see the [quickstart](/docs/en/self-hosted-environments-quickstart) for setup and [Deploy to production](/docs/en/self-hosted-environments-deploy) for the fleet recipes.

A [self-hosted environment](/docs/en/self-hosted-environments) runs Claude Code [cloud sessions](/docs/en/claude-code-on-the-web) on your own infrastructure, executed by a runner process you deploy. With no configuration, that runner clones the session's repository, spawns Claude Code, and cleans up. This page is for the platform engineer operating the runners: it covers the extension points for when those defaults don't fit, from per-session credential provisioning to replacing checkout entirely. Wrappers and hooks run as executable files on the runner host, which is Linux or macOS, and the examples on this page assume a POSIX shell.

A few hook environment variables on this page still use `pool`, such as `CLAUDE_RUNNER_POOL_ID`; the CLI flag and env var names use `environment`, such as `--environment-secret-file`.

## Wrapper scripts

Use a wrapper script when each session needs setup the runner can't do on its own:

* Provisioning short-lived credentials scoped to the session creator
* Exporting environment-specific secrets
* Preparing language toolchains
* Applying resource limits around the child process

The runner starts your wrapper in place of the Claude Code binary each time it starts a session, including when a session resumes or is requeued. End the wrapper by `exec`-ing into `$CLAUDE_RUNNER_CLAUDE_BIN`, the runner's own binary, so signals and exit codes propagate correctly.

Point `--exec-path`, or `SELF_HOSTED_RUNNER_EXEC_PATH`, at the wrapper when you start the runner, replacing `<writable-dir>` as the [quickstart](/docs/en/self-hosted-environments-quickstart#set-up-manually) describes:

```bash theme={null}
claude self-hosted-runner --environment-secret-file /etc/claude/environment-secret --base-dir '<writable-dir>' --exec-path /etc/claude/session-wrapper.sh
```

The runner sets the following in the wrapper's environment:

| Variable | Description |
| :- | :- |
| `CLAUDE_CODE_SESSION_ACCESS_TOKEN` | The session JWT, prefixed `sk-ant-cc-`. Its `act` claim identifies the session creator, with the creator's email when the creating surface recorded it. The value is the token at spawn time; refreshes arrive over the child's stdin, so a wrapper sees only the initial value. See [Verify session identity](/docs/en/self-hosted-environments-identity). Behind a [self-hosted Agent Proxy](/docs/en/self-hosted-agent-proxy), it's a [token that works only through the proxy](/docs/en/self-hosted-agent-proxy-deploy#how-runners-register-through-the-agent-proxy) instead, unless the runner [registers directly](/docs/en/self-hosted-agent-proxy-deploy#register-a-runner-directly-with-anthropic). |
| `CCR_SESSION_ACCOUNT_EMAIL` | The session creator's email, pre-extracted by the runner from the token's `act.email` claim without signature verification. Suitable for labelling, such as commit trailers. When the email gates credential issuance, verify the token and read the claim from it instead. See [Provision credentials scoped to the session creator](#provision-credentials-scoped-to-the-session-creator). Unset when the token carries no creator email, for example in sessions your organization's service identity creates. Treat as personally identifiable information. |
| `CLAUDE_RUNNER_CLIENT_PLATFORM` | The client surface that created the session, such as `web_claude_ai`, `desktop_app`, `ios`, `claude_code_cli`, or `scheduled_trigger`. Anthropic records the value once at session creation, so the wrapper and every lifecycle hook see the same value. Use it for adoption analytics and labelling only, not as an authorization signal. Unset when the session has no recorded or recognized surface. Requires Claude Code v2.1.229 or later. |
| `CLAUDE_RUNNER_CLAUDE_BIN` | Absolute path to the runner's own Claude Code binary. End your wrapper with `exec "$CLAUDE_RUNNER_CLAUDE_BIN" "$@"` to pass control to the pinned binary without hardcoding an install path. |
| `CLAUDE_CODE_REMOTE_SESSION_ID` | Session ID in the tagged `cse_...` form. This is the same session the [lifecycle hooks](#lifecycle-hooks) see as `CLAUDE_RUNNER_SESSION_ID` in `session_...` form; the UUID variables match across both, and substituting the `cse_` prefix with `session_` yields the ID shown in the session URL. |
| `CLAUDE_CODE_REMOTE_SESSION_UUID` | The same session ID in canonical UUID form, for systems that key on UUIDs. |
| `CLAUDE_CODE_REMOTE_SLACK_THREAD_URL` | For a [Claude Tag](https://claude.com/docs/claude-tag/overview) session that belongs to one Slack thread, the link to that thread. Unset for other sessions, and can be unset for a thread session too. |
| `CLAUDE_CODE_REMOTE_SLACK_THREAD_TS` | For a Claude Tag session that belongs to one Slack thread, that thread's Slack timestamp, such as `1700000000.000100`. Can be unset, and can be set when `CLAUDE_CODE_REMOTE_SLACK_THREAD_URL` isn't, so check each variable on its own. |
| `CLAUDE_CODE_REMOTE_SLACK_CHANNEL_ID` | For a Claude Tag session, the ID of the Slack channel or direct message that the session serves or that its thread is in, such as `C0123ABCDE`. A Slack timestamp identifies a message within one channel, so record this ID together with `CLAUDE_CODE_REMOTE_SLACK_THREAD_TS`. Unset for other sessions, and can be unset for a Claude Tag session too. |
| `CLAUDE_SESSION_INGRESS_TOKEN_FILE` | Absolute path to a per-session file holding the current session JWT, kept fresh across token refreshes. Shell subprocesses read it for their `Authorization` header when downloading attachments the user added to the session. `exec` preserves the variable automatically; a wrapper that rebuilds the child's environment must carry the variable over, or attachment downloads silently stop working. |
| `CLAUDE_CONFIG_DIR` | Per-session Claude config directory, written at session start from the snapshot of the runner host's config that the runner captures at startup; see [Permissions and tool approval](#permissions-and-tool-approval). Writes here are isolated to this session. The directory stays under `<base-dir>/_sessions/` after the session ends unless you start the runner with [`--remove-session-state`](/docs/en/self-hosted-environments-reference#runner-cli-flags); see [Reuse a pre-warmed checkout](/docs/en/self-hosted-environments-deploy#reuse-a-pre-warmed-checkout). |
| `CLAUDE_CODE_REMOTE_MCP_CONFIG` | Path to a file in `CLAUDE_CONFIG_DIR` holding the control plane's delivered MCP servers. If your wrapper rebuilds the child's environment, carry this variable, [`CLAUDE_CODE_REMOTE`](/docs/en/env-vars#variables), and `CLAUDE_CODE_ENVIRONMENT_KIND` over unchanged; the runner sets all three. If `CLAUDE_CODE_REMOTE` arrives but this variable or `CLAUDE_CODE_ENVIRONMENT_KIND` doesn't, the child stops stdio, HTTP, and SSE servers your wrapper adds with [`--mcp-config`](/docs/en/cli-reference#cli-flags) that an update of the delivered servers omits. Requires Claude Code v2.1.299 or later. |
| `ANTHROPIC_BASE_URL` | The API base URL the child will use, delivered by the control plane per session and normally `https://api.anthropic.com`. Don't override it: the session's inference credential is an Anthropic-issued OAuth token that other providers don't accept. |
| `CLAUDE_CODE_OAUTH_TOKEN` | The short-lived OAuth access token the child uses for model inference, with a lifetime of about 30 minutes. The runner re-mints it before expiry and delivers the rotation over the child's stdin, so a wrapper that doesn't [keep stdin attached](#keep-stdin-and-file-descriptor-3-attached) sees only the initial value. Don't rely on your organization's IP allowlist to bound this token's use: treat it as a bearer credential that stays usable for roughly 30 minutes if it leaks, and don't log it, write it to disk, or forward it outside the session container. Behind a self-hosted Agent Proxy, it's the session's [token that works only through the proxy](/docs/en/self-hosted-agent-proxy-deploy#how-runners-register-through-the-agent-proxy) instead, unless the runner [registers directly](/docs/en/self-hosted-agent-proxy-deploy#register-a-runner-directly-with-anthropic). |
| `CLAUDE_RUNNER_ALIVE_EVERY_MS` | The runner sets how often, in milliseconds, the child reports that it's alive when a [turn starts before the child initializes](/docs/en/self-hosted-environments-reference#session-startup-timeout). If your wrapper rebuilds the child's environment, carry this variable over, or the runner can release the session during that turn and log `no child output for <n> — releasing`. Requires v2.1.309 or later on the runner and child. |
| `CLAUDE_RUNNER_REPORT_READY_IDLE` | The runner sets this variable to `1` so the child reports when the session has loaded with nothing to run. If your wrapper rebuilds the child's environment, carry this variable over, or the `ready_idle_sessions` [metric](/docs/en/self-hosted-environments-reference#prometheus-metrics) stays at `0`. Requires v2.1.337 or later on the runner and child. |
| `SESSION_INGRESS_URL`, `CLAUDE_RUNNER_API_BASE_URL` | The Anthropic API address for session-scoped calls. If your wrapper rebuilds the child's environment, carry both variables over. Wrappers receive `CLAUDE_RUNNER_API_BASE_URL` from runners on v2.1.339 or later. |
| `CLAUDE_CODE_RUNNER_FORWARDER_ORIGIN` | When set, the address of the runner's [proxy-authorization listener](/docs/en/self-hosted-environments-deploy#what-the-runner-changes-while-a-proxy-authorization-flag-is-set). If your wrapper rebuilds the child's environment, carry this variable over. Requires v2.1.339 or later on the runner and child. |

The wrapper also inherits the rest of the child's managed environment, including any server-provided environment variables. `exec` propagates all of it automatically; if your wrapper spawns the child another way, forward the full environment.

You can read the `CLAUDE_CODE_REMOTE_SLACK_*` variables in your wrapper or [`command` hook](#command), and in what the session runs, such as shell commands, git hooks, and Claude Code hooks. The [`spawn-runner` hook](#the-spawn-runner-hook) doesn't receive them.

### Give a default to variables that can be unset

If your script uses `set -u`, expand `CCR_SESSION_ACCOUNT_EMAIL`, `CLAUDE_RUNNER_CLIENT_PLATFORM`, `CLAUDE_CODE_RUNNER_FORWARDER_ORIGIN`, `CLAUDE_CODE_REMOTE_SLACK_THREAD_URL`, `CLAUDE_CODE_REMOTE_SLACK_THREAD_TS`, and `CLAUDE_CODE_REMOTE_SLACK_CHANNEL_ID` with a default, such as `"${CCR_SESSION_ACCOUNT_EMAIL:-}"`. Each can be unset, and under `set -u` Bash stops with `unbound variable` when it expands an unset one.

### Quote the arguments and variables your script expands

Quote every argument and variable that the runner passes to your wrapper or [`command` hook](#command). Some values contain characters a shell acts on, because they hold JSON, whole sentences, or a [permission rule](/docs/en/permissions#permission-rule-syntax) such as `Bash(npm run test *)`.

* **Arguments**: pass them on as `"$@"`
* **Variables**: quote each one, as in `"${CLAUDE_CODE_REMOTE_SLACK_THREAD_URL:-}"`. The Slack thread link, for example, can contain `?` and `&`.
* **`eval` and `sh -c` strings**: don't substitute a value into a string that `eval` or `sh -c` runs, even inside quotes. Have that string reference the variable instead.

### Keep stdin and file descriptor 3 attached

The child's stdin is the runner's control channel. Token rotations and session-end signals arrive on it. The runner also opens a pipe on file descriptor 3 and reads the child's activity signals from it to drive idle and startup timeouts. A plain `exec "$CLAUDE_RUNNER_CLAUDE_BIN" "$@"` preserves both automatically.

If your wrapper backgrounds the child with a bare `&`, it severs the child's stdin. The session looks healthy until the initial OAuth token's roughly 30-minute lifetime expires, and then every API call that uses the token fails with `401 authentication_error`. If your wrapper must background the child, for example to keep a teardown trap alive, save stdin on file descriptor 9 and re-attach it explicitly:

```bash theme={null}
exec 9<&0   # the runner uses 3, and from v2.1.309 reserves 4 and 5
"$CLAUDE_RUNNER_CLAUDE_BIN" "$@" <&9 9<&- &
CHILD=$!
trap 'teardown' EXIT
wait "$CHILD"
```

You can redirect the child's stdout. Keep file descriptor 3 and stderr attached to the runner:

* **File descriptor 3**: carries the child's activity signals to the runner. Don't close it or reuse it in the wrapper.
* **File descriptors 4 and 5**: runners on Claude Code v2.1.309 or later reserve them for the child. Don't close or reuse them in the wrapper. If your wrapper uses either, for example to save stdin, move that use to a descriptor from 6 to 9, which earlier versions leave free too.
* **stderr**: when the wrapper or the child exits non-zero, the runner posts the last lines of stderr to the session and prints them in its own log. The session's user sees those lines, so don't print secrets to stderr, and remove `set -x` before you deploy the wrapper. If you redirect stderr, sessions still run, but the runner reports a failure with the exit code alone.

### Pass the system prompt flags through

The system prompt and appended system prompt that Anthropic's control plane sends for a session reach your wrapper as file paths, not as inline text. The runner writes each prompt to a file in the session's config directory, `CLAUDE_CONFIG_DIR`, and passes its path in the arguments your wrapper receives, as [`--system-prompt-file <path>` or `--append-system-prompt-file <path>`](/docs/en/cli-reference#system-prompt-flags).

Runners on Claude Code v2.1.281 or later deliver the prompts as files. Before v2.1.281, the runner passed them as `--system-prompt <text>` and `--append-system-prompt <text>`.

In your wrapper script or [`command` hook](#command), handle these flags as follows:

* **Pass them through**: end the wrapper with `exec "$CLAUDE_RUNNER_CLAUDE_BIN" "$@"`, which forwards the file flags along with every other argument. Don't drop or rewrite them. If a session loses a prompt file flag, it runs without the instructions the control plane sent for it.
* **On a runner at v2.1.281 or later, a file flag you append replaces the server's, never adds to it**: each prompt file flag takes a single value and Claude Code keeps the last occurrence, so if you append `--append-system-prompt-file <path>` after `"$@"`, your file's contents replace the server's appended instructions. To add instructions on top of the server's, put them in the runner image's `CLAUDE.md`, which the runner [seeds into every session's user-level config](#how-each-session’s-config-is-assembled).

#### Fix `Argument list too long` at session start

On Linux, if you join the control plane's prompt and your own text into one `--append-system-prompt` argument, the runner logs a line like this once the argument reaches 128 KB:

```text theme={null}
Session <id> finished: failed — reason: child exited 126: /opt/wrapper.sh: line 9: /usr/local/bin/claude: Argument list too long
```

Linux limits each single argument to 32 memory pages, or 128 KB with the usual 4 KB pages. The figure from `getconf ARG_MAX`, often 2 MB, is a separate limit on all arguments and the environment together.

On Claude Code v2.1.283 or later, leave the file flags in `"$@"` and pass only your own text as `--append-system-prompt`. Claude Code [uses both](/docs/en/cli-reference#system-prompt-flags), the control plane's prompt first and then your own text:

```bash theme={null}
exec "$CLAUDE_RUNNER_CLAUDE_BIN" "$@" --append-system-prompt "$(cat /opt/team-instructions.md)"
```

On Linux, if your own text reaches 128 KB, move it to the runner image's `CLAUDE.md`, because it's still one argument.

On v2.1.281 or v2.1.282, that command exits with `Cannot use both --append-system-prompt and --append-system-prompt-file`. On earlier versions, your text replaces the control plane's prompt with no error. On any of them, update first, or move your own text to `CLAUDE.md`.

### Provision credentials scoped to the session creator

Use the `decode-token` subcommand to read claims from the session JWT. It reads the token from an argument, from `CLAUDE_CODE_SESSION_ACCESS_TOKEN`, or from stdin, in that order; see [Verify the token inside the session](/docs/en/self-hosted-environments-identity#verify-the-token-inside-the-session) for what it checks. Behind a self-hosted Agent Proxy, `decode-token` needs a runner that [registers directly](/docs/en/self-hosted-agent-proxy-deploy#register-a-runner-directly-with-anthropic).

The example below decodes the creator identity, exchanges it for short-lived AWS credentials, and execs into Claude Code:

```bash theme={null}
#!/bin/bash
# Key on the stable Anthropic user ID and require a human creator.
CREATOR_SUB=$("$CLAUDE_RUNNER_CLAUDE_BIN" self-hosted-runner decode-token \
  | jq -re '.act.sub // "" | select(startswith("user:"))') \
  || { echo "decode-token: verification failed or no human creator" >&2; exit 1; }

creds=$(your-sts-helper assume-role --subject "$CREATOR_SUB") \
  || { echo "credential exchange failed" >&2; exit 1; }
eval "$creds"

exec "$CLAUDE_RUNNER_CLAUDE_BIN" "$@"
```

Use `jq -re` rather than `jq -r` when the extracted claim gates an auth decision, so an absent claim exits non-zero instead of passing the literal string `null` downstream. Sessions created by an organization service identity, such as bot and agent sessions, carry an `agent:` subject rather than `user:`, so this example refuses them; if your environment serves those sessions, decide explicitly whether the wrapper falls back to a default credential for them instead of exiting. When your credential exchange needs the email instead, read `.act.email` and handle its absence: the token carries it only when the creating surface recorded it, and a [CLI-dispatched session](/docs/en/self-hosted-environments-testing#run-the-test-loop) can lack it. For the full claim reference and verification from services outside the runner, see [Verify session identity](/docs/en/self-hosted-environments-identity).

## Lifecycle hooks

Lifecycle hooks replace stages of the runner's per-session pipeline with your own scripts. Point the runner at a directory of hooks with `--hooks-dir <path>`, or `SELF_HOSTED_RUNNER_HOOKS_DIR`. The runner looks for executable files with well-known names; any hook that isn't present falls through to the built-in behavior, so you only write the ones you need. Hooks run with the runner's own privileges, and session children share that UID, so mount the hooks directory read-only, or bake it into the image, so session code can't modify it; see the [hardening section](/docs/en/self-hosted-environments-deploy#harden-your-deployment).

These hooks are distinct from [Claude Code hooks](/docs/en/hooks), which run inside the session; lifecycle hooks run on the runner, around the session.

### checkout

Runs for each repository each time the runner starts a session, including when the session resumes or is requeued, in place of the runner's built-in clone and fetch. Use the hook to clone from a read-through mirror that you reach over HTTPS or SSH, seed a working tree from an archive, or apply per-session git auth.

The runner sets these variables, and may set other `CLAUDE_RUNNER_` variables that the table doesn't list:

| Variable | Description |
| :- | :- |
| `CLAUDE_RUNNER_REPO_URL` | Repository URL to clone, after any `--git-host-rewrite` and `--git-ssh-rewrite` have been applied |
| `CLAUDE_RUNNER_REPO_REF` | Revision to check out, as the session requested it: a branch, tag, commit SHA, or full reference name such as `refs/heads/<branch>` or `refs/pull/<number>/head`. Empty means the repository's default branch. |
| `CLAUDE_RUNNER_CHECKOUT_PATH` | Absolute path where the working tree must be left. See [Checkout folder names](#checkout-folder-names). |
| `CLAUDE_RUNNER_SESSION_ID` | Session ID in the tagged `session_...` form, for logging and correlation |
| `CLAUDE_RUNNER_SESSION_UUID` | The same session ID in canonical UUID form |
| `CLAUDE_RUNNER_API_BASE_URL` | Anthropic API base URL for session-scoped calls |
| `CLAUDE_RUNNER_CLIENT_PLATFORM` | The client surface that created the session, such as `web_claude_ai`, `desktop_app`, or `ios`. Unset when the session has no recorded or recognized surface, so reference it as `"${CLAUDE_RUNNER_CLIENT_PLATFORM:-}"` under `set -u`. Requires Claude Code v2.1.229 or later. |
| `CLAUDE_CODE_SESSION_ACCESS_TOKEN` | The session access token, for session-scoped API calls. Behind a self-hosted Agent Proxy, [register the runner directly](/docs/en/self-hosted-agent-proxy-deploy#register-a-runner-directly-with-anthropic) to verify it, or to send it anywhere except a git fetch from Anthropic-managed git. |
| `GIT_CONFIG_COUNT`, `GIT_CONFIG_KEY_n`, `GIT_CONFIG_VALUE_n` | Git settings the runner fixes for the git your hook runs. [Git configuration inside lifecycle hooks](#git-configuration-inside-lifecycle-hooks) describes them. Requires Claude Code v2.1.280 or later. |

The script must leave a working tree at `CLAUDE_RUNNER_CHECKOUT_PATH` checked out at the requested revision. A detached HEAD works, because the runner creates the session's working branch on top.

After your hook returns, the runner verifies that `CLAUDE_RUNNER_CHECKOUT_PATH` contains a `.git`. If your hook materializes a non-git source such as Perforce or an unpacked tarball, set `CLAUDE_RUNNER_SKIP_GIT_VERIFY=1` in the runner's environment to skip that check. Git-based flows such as working-branch creation and pushing results require a git checkout, so export outcomes from non-git trees with a [`post-session` hook](#post-session).

#### Checkout folder names

`CLAUDE_RUNNER_CHECKOUT_PATH` ends in a folder named `<repo-owner>-<repo>`, such as `acme-api`. Two repositories in a session can't share a folder, even when their names differ only in case. For example, if a session lists `acme/api` and then `Acme/API`, the first gets `acme-api` and the second gets `Acme-API-2`.

#### Get git credentials in the hook

To authenticate git in the `checkout` hook, get a per-session clone credential from the session's identity or fall back to the host's git authentication:

* **Per-session clone credential**: verify `CLAUDE_CODE_SESSION_ACCESS_TOKEN` with a standard JWT library against the JWKS endpoint under `CLAUDE_RUNNER_API_BASE_URL`, as described in [Verify the token from your service](/docs/en/self-hosted-environments-identity#verify-the-token-from-your-service). Then have your credential service issue a short-lived clone credential for the identity in the token's `act` claim. Key that credential on `act.sub`, and don't require `act.email`. Behind a self-hosted Agent Proxy, verifying the token needs a runner that [registers directly](/docs/en/self-hosted-agent-proxy-deploy#register-a-runner-directly-with-anthropic).
* **Host git authentication**: use whatever git authentication the host already has, such as an SSH agent, credential helper, or `.netrc`.

The [`decode-token` example](/docs/en/self-hosted-environments-identity#verify-the-token-inside-the-session) doesn't work in this hook, because `CLAUDE_RUNNER_CLAUDE_BIN` isn't set.

#### Refuse a session

To refuse a session without other runners trying it, exit `108` from the `checkout` hook. Requires Claude Code v2.1.330 or later.

This example refuses the session when your access check fails:

```bash theme={null}
your-access-check || { echo "Request access first" >&2; exit 108; }
```

The session fails with `A script of this self-hosted environment refused the session`. Keep secrets out of the hook's stderr, because the user sees its tail. A repository [added mid-session](/docs/en/self-hosted-environments-deploy#additional-limitations) skips the hook until the session resumes.

#### When the hook fails

If the hook exits 0 without leaving a usable checkout behind, or exits with a non-zero status other than [`108`](#refuse-a-session), the runner fails the session or skips the repository:

* **A repository the session pushes results to**: the runner fails the session, and on a non-zero exit surfaces the tail of the script's stderr to the user. Write the reason to stderr as one short line, write it last, and then exit non-zero. Don't print secrets to stderr, and remove `set -x` before you deploy the hook.

  If git's `couldn't find remote ref` appears in roughly the last 4 KB of the hook's stderr, the runner reports a missing branch instead. If that branch exists, see [A session fails with `couldn't be found in the remote repository` or `couldn't find remote ref`](/docs/en/self-hosted-environments-deploy#no-longer-exists-on-the-remote).
* **A repository the session only reads from**, such as a repository added to a running session: the runner skips it and continues with the remaining repositories. The runner posts a `Skipped` step to the session and tries to remove whatever the hook left at the checkout path.

  When the `Skipped` step mentions the checkout hook, find the failure detail on the `[runner:warn] checkout hook failed` line in the runner's log. When the step says a source ref `no longer exists on remote`, see [A session fails with `couldn't be found in the remote repository` or `couldn't find remote ref`](/docs/en/self-hosted-environments-deploy#no-longer-exists-on-the-remote). If skipping leaves the session with no repository at all, the runner fails the session anyway.

The runner can remove, move, or leave the checkout path after a session ends.

### post-session

Runs after the Claude Code child has exited and before the runner tears the workspace down. This hook is your only chance to save uncommitted work, because uncommitted tracked changes don't survive on either path:

* **At `--capacity` above one**: the runner deletes per-session worktrees right after the hook returns
* **At `--capacity 1`**: the reused [canonical clone](/docs/en/self-hosted-environments-deploy#reuse-a-pre-warmed-checkout) is hard-reset or cloned again when the next session starts

Typical uses are pushing a snapshot branch of uncommitted changes, archiving logs, or emitting a session-ended event to your own systems.

The hook fires when a session that spawned a child process ends; the `CLAUDE_RUNNER_EXIT_REASON` values below enumerate the cases. It can't fire when the runner terminates abruptly, such as a VM preemption or a power loss. If you need guarantees against abrupt termination, snapshot periodically from inside the session with a Claude Code `PostToolUse` hook instead.

Your hook can read these variables, which the runner sets:

| Variable | Description |
| :- | :- |
| `CLAUDE_RUNNER_SESSION_ID` | Session ID in the tagged `session_...` form |
| `CLAUDE_RUNNER_SESSION_UUID` | The same session ID in canonical UUID form |
| `CLAUDE_RUNNER_EXIT_REASON` | How the session ended; see the values below the table |
| `CLAUDE_RUNNER_WORKSPACE_PATHS` | Colon-separated absolute paths of the session's working trees. Empty for zero-repo sessions. |
| `CLAUDE_RUNNER_DEBUG_LOG_PATH` | Path to the session's debug log, still on disk while the hook runs |
| `CLAUDE_RUNNER_API_BASE_URL` | Anthropic API base URL for session-scoped calls |
| `CLAUDE_RUNNER_CLIENT_PLATFORM` | The client surface that created the session, such as `web_claude_ai`, `desktop_app`, or `ios`. Unset when the session has no recorded or recognized surface, so reference it as `"${CLAUDE_RUNNER_CLIENT_PLATFORM:-}"` under `set -u`. Requires Claude Code v2.1.229 or later. |
| `CLAUDE_CODE_SESSION_ACCESS_TOKEN` | The session access token, for session-scoped API calls. Behind a self-hosted Agent Proxy, [register the runner directly](/docs/en/self-hosted-agent-proxy-deploy#register-a-runner-directly-with-anthropic) to verify or exchange it, or to send it to the Anthropic API directly. |
| `GIT_CONFIG_COUNT`, `GIT_CONFIG_KEY_n`, `GIT_CONFIG_VALUE_n` | Git settings the runner fixes for the git your hook runs. [Git configuration inside lifecycle hooks](#git-configuration-inside-lifecycle-hooks) describes them. Requires Claude Code v2.1.280 or later. |

`CLAUDE_RUNNER_EXIT_REASON` takes one of four values:

* `completed`: the session ended cleanly. The Claude Code process exited normally, or exited by itself after the session was archived or deleted.
* `failed`: the Claude Code process crashed, or setup failed after it started.
* `interrupted`: the session was stopped or taken off this runner, for example:
  * The runner released the session to free the slot.
  * The session timed out at startup.
  * The server moved the session off this runner.
  * The runner's poll noticed an archive or delete before the process exited.
  * The runner was draining.
  * The session outlasted its [`--kill-session-after-min`](/docs/en/self-hosted-environments-reference#runner-cli-flags) limit.
* `abandoned`: reserved for a session another runner claimed. The hook doesn't currently fire in that case.

Some sessions that the hook reports as `interrupted` count as `completed` in the [session lifecycle counters](/docs/en/self-hosted-environments-reference#session-lifecycle-counter-semantics). The counters count a release, a startup timeout, a server move, and an archive or delete that the runner's poll noticed first as `completed`.

The hook's exit status never affects the session outcome; a failure is logged and ignored. The runner waits up to `--post-session-hook-timeout-sec`, 60 seconds by default, on every session end including runner shutdown. This example saves uncommitted work to a rescue branch:

```bash theme={null}
#!/usr/bin/env bash
set -u
export GIT_ALLOW_PROTOCOL=${GIT_ALLOW_PROTOCOL:-https:http:ssh}
IFS=':'
rc=0  # becomes 1 when a step fails; a non-zero exit makes the runner log it
# -c overrides beat repo-local settings, blocking session-written fsmonitor,
# hook-path, and gpg-program config from executing code with the hook's
# privileges. -c commit.gpgsign=false also leaves these rescue commits
# unsigned under --configure-git.
# Repo-local credential.helper and pushurl still apply, and on a runner
# before v2.1.280 so does core.sshCommand; see the note below the script
# before you give this push a credential.
g() { git -c core.fsmonitor=false -c core.hooksPath=/dev/null \
        -c commit.gpgsign=false "$@"; }
for ws in $CLAUDE_RUNNER_WORKSPACE_PATHS; do
  cd "$ws" || { rc=1; continue; }
  g add -A || rc=1
  g diff-index --cached --quiet HEAD && continue  # nothing to save
  g commit -q -m "runner snapshot: $CLAUDE_RUNNER_SESSION_ID ($CLAUDE_RUNNER_EXIT_REASON)" || { rc=1; continue; }
  g push -q origin "HEAD:refs/heads/rescue/$CLAUDE_RUNNER_SESSION_ID" || rc=1
done
exit "$rc"
```

The `GIT_ALLOW_PROTOCOL` line in the script limits git to HTTPS, HTTP, and SSH remotes. If the runner's environment already sets a non-empty `GIT_ALLOW_PROTOCOL` list of its own, the script keeps that list.

The hook pushes with whatever git credentials are available in its own environment on the runner host. Under the [no-credentials-in-the-image posture](/docs/en/self-hosted-environments-deploy#configure-git), including when the built-in clone goes through the Anthropic git proxy, there are none, so mint a short-lived push credential inside the hook before pushing: exchange the session token the hook receives in `CLAUDE_CODE_SESSION_ACCESS_TOKEN` with your own token service, verifying it as [Verify session identity](/docs/en/self-hosted-environments-identity) describes.

> [!NOTE]
>
> Behind a self-hosted Agent Proxy, exchanging the session token needs a runner that [registers directly](/docs/en/self-hosted-agent-proxy-deploy#register-a-runner-directly-with-anthropic).

Treat any credential your hook gives git as one a session can obtain, and mint it so that it can do no more than this push. Git in your hook reads configuration files that a session can write, and a credential helper or filter driver named in one of them runs with your hook's privileges. Settings in those files can also change where a push goes, whatever remote you name. For the git settings the runner fixes in your hook and the ones it leaves to those files, see [Git configuration inside lifecycle hooks](#git-configuration-inside-lifecycle-hooks).

#### Hook timing when the runner releases a session

A released session can resume on another runner. On a runner on v2.1.236 or later, what the session was doing at release decides whether it can resume before this hook finishes:

* **Idle after a turn, or timed out at startup**: the runner stops the child and runs this hook to completion. Only then does it release the session. A user message sent while the hook runs can't resume the session on another runner before the hook finishes.
* **Waiting for the user to answer a prompt, such as a permission prompt**: the runner releases the session first, then runs this hook. A user message sent while the hook runs can resume the session on another runner before the hook finishes.

This applies whenever the runner releases a session: at the idle timeout, at the [`--retire-at`](/docs/en/self-hosted-environments-reference#runner-cli-flags) time, and, on a runner on v2.1.260 or later, at a session's [`--kill-session-after-min`](/docs/en/self-hosted-environments-reference#runner-cli-flags) limit. A session whose turn has ended and that holds only background tasks counts as idle here. Before v2.1.236, the runner released the session first and then ran this hook in both cases.

During a `SIGTERM` drain, the runner holds the session lease until the hook finishes; see [Shutdown timing](/docs/en/self-hosted-environments-deploy#shutdown-timing).

### Git configuration inside lifecycle hooks

The `checkout` and `post-session` hooks run with the session's access token in their environment, and the git they run reads configuration files that sessions can write, such as `~/.gitconfig` and a checkout's `.git/config`. Before either hook runs, the runner sets git settings in the hook's environment, including the ones below, as `GIT_CONFIG_COUNT`/`GIT_CONFIG_KEY_n`/`GIT_CONFIG_VALUE_n` pairs and git environment variables. Git ranks those above every configuration file, and they apply only to the git your hooks run, not to the session's own git. At startup, the runner prints a `[runner:git] lifecycle hooks:` line that shows the hooks path, allowed protocols, gpg programs, and signing mode in effect. Requires Claude Code v2.1.280 or later.

* **Git hooks**: unless you supply a value, `core.hooksPath` is `/dev/null`, so git skips the hooks in a repository's `.git/hooks` and any hooks directory that `~/.gitconfig` names. To supply one, export `core.hooksPath` as a `GIT_CONFIG_KEY_n`/`GIT_CONFIG_VALUE_n` pair in the runner's environment. The runner also reads `core.hooksPath` from the system git configuration, and uses it only when the runner's user can't write that file, the directory it names, or the hook files in it. When the runner ignores a value, a `[runner:warn]` line at startup names the value and the reason.
* **File system monitor**: `core.fsmonitor` is empty, so git in your hook doesn't run a monitor program that a configuration file names.
* **Remote protocols**: `GIT_ALLOW_PROTOCOL` is `https:http:ssh`. A clone, fetch, or push that uses a local path, a `file://` URL, or a `git://` URL fails with `fatal: transport 'file' not allowed` or `fatal: transport 'git' not allowed`.
* **SSH command and credential prompt**: git in your hook ignores `core.sshCommand` and `core.askPass` from configuration files. To use your own SSH command, set `GIT_SSH_COMMAND` in the runner's environment. To use a credential prompt program, set `GIT_ASKPASS` there. Sessions inherit the runner's environment, so both variables also reach the session's own git. Don't put a credential in either.
* **gpg programs**: `gpg.program`, `gpg.openpgp.program`, `gpg.x509.program`, and `gpg.ssh.program` are paths the runner sets, never values from a configuration file.
* **Commit signing**: with [`--configure-git`](/docs/en/self-hosted-environments-deploy#let-the-runner-configure-git), commits you make from a hook are signed as the session. Without the flag, `commit.gpgsign` and `tag.gpgsign` are `false`.

To change one of these settings, use the runner's environment or a `git -c` option inside the hook:

* **Configuration pairs**: a `GIT_CONFIG_KEY_n`/`GIT_CONFIG_VALUE_n` pair you export in the runner's environment replaces the runner's value for the same key. Number your pairs from `0` and set `GIT_CONFIG_COUNT` to how many there are. When the last pair the count announces is missing, the runner ignores all of your pairs and logs a `[runner:warn]` line at startup.
* **Git environment variables**: the runner leaves `GIT_ALLOW_PROTOCOL`, `GIT_SSH_COMMAND`, and `GIT_ASKPASS` as you set them in its environment.
* **`git -c` options**: a `git -c` option inside the hook overrides a `GIT_CONFIG_KEY_n` pair, the runner's or yours. It doesn't change `GIT_ALLOW_PROTOCOL`, `GIT_SSH_COMMAND`, or `GIT_ASKPASS`, which git reads ahead of any configuration.

Git in your hook still reads every setting the runner doesn't set, such as credential helpers, `url.*.insteadOf` rewrites, and filter drivers, from every configuration file, including the ones sessions can write. A credential helper or filter driver named in one of those files runs as a program with your hook's privileges, and configuration in those files can still change where a push from your hook goes, including a push to a URL you pass on the command line.

Before v2.1.280, the runner set none of these settings, and under `--configure-git` a commit made from a hook failed unless the hook passed `-c commit.gpgsign=false`.

### command

Runs after checkout each time a session starts or resumes, in place of the built-in child spawn. The hook receives the same environment as a [wrapper script](#wrapper-scripts) and should `exec` into `"$CLAUDE_RUNNER_CLAUDE_BIN"` the same way. Use the `command` hook to keep all customization in one hooks directory; use `--exec-path` when the wrapper lives elsewhere. If `--exec-path` is also set, the flag takes precedence and the `command` hook is ignored.

Always `exec` the runner's own binary rather than a PATH-resolved `claude`; otherwise you defeat [version pinning](/docs/en/self-hosted-environments-deploy#pin-the-version).

## On-demand runners

Instead of running a fixed fleet, you can boot one runner per session. The orchestrator is a separate, stateless subcommand that polls Anthropic for spawn requests, one per session that's queued with no runner available, and runs your `spawn-runner` hook for each. Your hook submits a workload to your platform: a Kubernetes Job, an EC2 instance, a Nomad dispatch.

On-demand runners improve credential hygiene. On a fixed fleet, every runner host has the environment secret and runs user sessions. When your hook starts each runner on a different host from the orchestrator, the environment secret stays only on the orchestrator host, away from user sessions. Each spawned runner receives a single-use work order that registers exactly one runner and then expires.

To start the orchestrator, pass the environment secret and a hooks directory containing an executable `spawn-runner` script:

```bash theme={null}
claude self-hosted-runner orchestrator \
  --environment-secret-file /etc/claude/environment-secret \
  --hooks-dir /etc/claude/hooks
```

The orchestrator keeps no state between polls, so you can run two or more replicas against the same environment for availability. Each spawn request is claimed server-side by exactly one replica. All replicas must use the same `--expected-spawn-seconds` value; see the [hook contract](#the-spawn-runner-hook).

> [!NOTE]
>
> With a [self-hosted Agent Proxy](/docs/en/self-hosted-agent-proxy), start the orchestrator with `--agent-proxy-url https://<proxy-host>:8443`. The `spawn-runner` hook receives the proxy's address as `SELF_HOSTED_RUNNER_AGENT_PROXY_URL` and must set it on each runner it starts. On a new setup, put the [runner egress rule](/docs/en/self-hosted-agent-proxy-setup#apply-the-runner-egress-rule) in place before the first runner starts. See [Point runners at the Agent Proxy](/docs/en/self-hosted-agent-proxy-setup#point-runners-at-the-agent-proxy).

### The spawn-runner hook

The orchestrator runs `${hooks-dir}/spawn-runner` once per spawn request. The hook must submit work asynchronously, without waiting for the runner to boot, and return within `--hook-timeout`, 60 seconds by default. The hook receives:

| Variable | Description |
| :- | :- |
| `CLAUDE_RUNNER_WORK_ORDER_FILE` | Path to a temp file containing the signed work-order JWT the new runner registers with. Deleted after the hook exits. Don't log the file's contents. |
| `CLAUDE_RUNNER_ORDER_ID` | Opaque idempotency key, unique per spawn request and safe for Kubernetes resource names. Use only the order ID as your provisioner's dedup key. |
| `CLAUDE_RUNNER_SESSION_ID` | The session this request is for, as the `session_...` ID in the session's URL. It repeats on every re-request for the session, so use it for logging and routing, not as a dedup key. Empty for pre-warming requests, which boot a standby runner ahead of any specific session when [`--min-idle`](/docs/en/self-hosted-environments-reference#orchestrator-cli-flags) is set. |
| `CLAUDE_RUNNER_SESSION_UUID` | The same session ID in canonical UUID form. Empty for pre-warming requests. |
| `CLAUDE_RUNNER_ATTEMPT` | A per-session counter to use for logging. It isn't a retry count or a request count. `0` for pre-warming requests, though a request for a session can carry `0` too. |
| `CLAUDE_RUNNER_ORDER_SERVER_TIME` | Server time from the poll response's HTTP `Date` header. When the hook verifies the work-order JWT's `exp`, compare against this value instead of the local clock to tolerate skew. Empty when the gateway omitted the header. |
| `CLAUDE_RUNNER_POOL_ID` | The ID of the environment the new runner should join, in `ccpool_...` form |
| `CLAUDE_RUNNER_ACCOUNT_ID` | Tagged ID of the account that enqueued the session. Use it for per-account routing, quota, or chargeback, not as a dedup key. Empty when unavailable. |
| `CLAUDE_RUNNER_ACCOUNT_EMAIL` | Email of the account that enqueued the session. Empty when unavailable. Treat the email as personally identifiable information and don't log it. |
| `CLAUDE_RUNNER_PRIMARY_REPO_URL` | URL of the session's first git source, for routing to a runner with that repository pre-warmed. Empty when the session has no git sources. |
| `CLAUDE_RUNNER_PRIMARY_REPO_REVISION` | Revision of the session's first git source: branch, SHA, tag, or full reference name. Empty when unspecified. |
| `CLAUDE_RUNNER_REPO_SOURCES` | JSON array of `{url, revision}` for all the session's git sources, for hooks that route on a secondary repository. Empty when there are no sources. |
| `CLAUDE_RUNNER_CORRELATION_ID` | The correlation ID supplied at session create, echoed back so the hook can map this work order to the request that created the session. Empty when the session has none. |
| `CLAUDE_RUNNER_META_<LABEL>` | The session's value for a label you named with [`--hook-label`](/docs/en/self-hosted-environments-reference#orchestrator-cli-flags). Can be unset. Read label `size` as `"${CLAUDE_RUNNER_META_SIZE:-}"`. |
| `CLAUDE_RUNNER_CLIENT_PLATFORM` | The client surface that created the session, such as `web_claude_ai`, `desktop_app`, `ios`, or `scheduled_trigger`, for adoption analytics. Unset when the session has no recorded or recognized surface, and for pre-warming requests; check it with `[ -n "${CLAUDE_RUNNER_CLIENT_PLATFORM:-}" ]`, which stays safe under `set -u`. |
| `CLAUDE_RUNNER_SPAWN_REASON` | [Why Anthropic sent this spawn request](#find-out-why-a-spawn-request-was-sent), such as `runner_lost` or `resumed`. Unset when the request carries no well-formed reason, so read it as `"${CLAUDE_RUNNER_SPAWN_REASON:-}"`. Requires Claude Code v2.1.318 or later on the orchestrator |

The spawned runner registers with the work order in place of the environment secret:

* **Start it with the work order**: point [`--environment-secret-file`](/docs/en/self-hosted-environments-reference#runner-cli-flags) at a file containing the work-order JWT, or set `SELF_HOSTED_RUNNER_ENVIRONMENT_SECRET` to the JWT value.
* **Copy the JWT before the hook exits**: the orchestrator deletes the work-order file after the hook exits, so copy the JWT into the workload you submit, such as a Kubernetes Secret on the spawned Job, rather than passing the file path through.
* **Use `--capacity 1` on spawned runners**: a session-bound work order registers exactly one runner bound to that session, so a higher capacity adds slots that never receive work, and the runner logs a warning at startup.
* **Pre-warming work orders register unbound**: the standby runner isn't bound to a session and claims queued work like a fixed-fleet runner.

The contract has four rules, whichever platform your hook provisions on:

1. **Be idempotent on `CLAUDE_RUNNER_ORDER_ID`.** Redelivery of the same request must spawn at most one runner. Derive a deterministic resource name from the order ID and let your platform reject the duplicate. Don't key on `CLAUDE_RUNNER_SESSION_ID` instead. Every re-request for a session carries the same session ID with a new order ID. A workload named or deduplicated by the session ID isn't created again while the first one exists.
2. **Don't retry the workload.** One order ID means at most one created workload. If the runner never registers, Anthropic re-requests with a fresh order ID after `--expected-spawn-seconds`.
3. **Use the exit-code contract.** Exit with the status that matches the outcome:

   * **Exit 0**: submitted.
   * **Exit 1, or still running when `--hook-timeout` ends**: retryable failure. The session backs off and is re-offered. After 10 failed requests in a row, it's blocked as it is after exit 2 or higher.
   * **Exit 2 or higher**: non-retryable failure. The session is blocked from spawning again until a user sends it a new message or an [Owner](/docs/en/cloud-environments#organization-shared-environments) selects **Retry** on it in the environment's **Activity** tab.

   While a session backs off, it shows **Queued** in the **Activity** tab. Once blocked, it shows **Failed**. In either state, expand the session to read the spawn error, taken from the last 512 characters of the hook's stderr. Write an actionable error to stderr, and no secrets. In a shell hook, [keep transient failures retryable](#keep-transient-failures-retryable-in-a-shell-hook).

   A pre-warming request has no session to fail: the orchestrator logs a non-zero exit locally only, and the server re-requests the spawn after the `--expected-spawn-seconds` lease expires.
4. **Set `--expected-spawn-seconds` to at least your p99 time from spawn request to runner registration.** Measure from when the orchestrator receives the spawn request, and include any wait for capacity on your platform as well as boot time. This value is the server-side lease, and the work order expires with it, so a runner whose workload takes longer can't register. All orchestrator replicas must use the same value.

The hook's stdout and stderr appear in the orchestrator's log, so keep secrets out of them.

If sessions stay queued, check the orchestrator's `/healthz` body for queue counts, then open your environment's **Activity** tab on the [**Cloud environments** admin page](https://claude.ai/admin-settings/cloud-environments). Expand a failed session there for its spawn error, and select **Retry** to re-request it.

#### Fix re-opened sessions that stay Queued or show Failed

If re-opened sessions stay **Queued** or show **Failed**, or your hook times out on them, one cause is a hook that names or deduplicates workloads by the session ID. A session is re-opened when its user sends it a message after its runner has exited. For example, take a hook that builds each workload's name like this:

```bash theme={null}
name="runner-${CLAUDE_RUNNER_SESSION_ID}"
```

1. At the session's first spawn request, the hook creates a workload with that name, and a runner starts
2. The runner exits, for example after [`--release-idle-session-min`](#make-on-demand-runners-exit-when-idle), and the user later re-opens the session
3. The session's next spawn request carries the same session ID and a new order ID, so the hook builds the same name
4. If your platform still has the workload from the first request, because nothing [removed](#make-on-demand-runners-exit-when-idle) it when its runner exited, the hook creates no new workload and no runner starts
5. Each later spawn request for the session ends the same way

Open your own hook and read what it does when the workload already exists, for example when your platform rejects the duplicate name.

The following table lists hook responses and what the re-opened session shows in the **Activity** tab:

| When the workload exists, your hook | **Queued** changes to **Failed** | Spawn error |
| :- | :- | :- |
| Exits 0 without creating anything | After 10 such requests in a row | `runner did not register within ETA after max attempts` |
| Exits 1 | After 10 such requests in a row | Your hook's stderr tail, or `exit 1` if it wrote nothing to stderr |
| Exits 2 or higher | Right away | Your hook's stderr tail, or `exit` and the code, such as `exit 2`, if it wrote nothing to stderr |
| Waits until `--hook-timeout` ends | After 10 such requests in a row | Your hook's stderr tail, or `spawn-runner hook timed out after 60000ms` if it wrote nothing to stderr |

In the last row's spawn error, `60000` is your `--hook-timeout` in milliseconds. When a hook waits until `--hook-timeout` ends, the orchestrator's log also gets a `timed out after` line.

To fix the hook, build each name or key from `CLAUDE_RUNNER_ORDER_ID`, as [rule 1 of the hook contract](#the-spawn-runner-hook) requires. In the example, the name becomes:

```bash theme={null}
name="runner-${CLAUDE_RUNNER_ORDER_ID}"
```

If your hook waits, also make it exit once it has submitted the workload, because a waiting hook [delays its orchestrator's next hooks](/docs/en/self-hosted-environments-reference#orchestrator-cli-flags). After you change the hook, check each stuck session's status in the **Activity** tab:

* **Queued**: the session gets its next spawn request on its own
* **Failed**: select **Retry** on it as an Owner, or have its user send it a new message

#### Make on-demand runners exit when idle

By default, a runner your hook starts doesn't exit when its session's turn finishes, so the workload you submitted keeps running. To make runners exit, have your hook pass these [runner flags](/docs/en/self-hosted-environments-reference#runner-cli-flags):

| Flag, with an example value | Pass it to | What it does |
| :- | :- | :- |
| `--release-idle-session-min 30` | Every runner your hook starts | The runner releases its session after that many idle minutes and then exits 0. The session resumes when its user sends their next message, but [work it hadn't pushed is gone](/docs/en/self-hosted-environments-deploy#resumed-sessions-lose-unpushed-work). [Hold a session](/docs/en/self-hosted-environments-deploy#keep-an-idle-session-while-its-processes-run) for processes it left running. |
| `--kill-session-after-min 480` | Every runner your hook starts | Limits each session to that many minutes, as a backstop for [sessions that don't count as idle](/docs/en/self-hosted-environments-deploy#some-sessions-don’t-count-as-idle), so set it above your longest expected session |
| `--exit-if-unused-min 60` | Standby runners, which your hook starts for pre-warming requests | A standby that never takes a session exits after that many minutes. If you set [`--min-idle`](/docs/en/self-hosted-environments-reference#orchestrator-cli-flags), you get a replacement unless the standby was surplus, so use a value well above your boot time. |

Remove the workload when the runner exits, for example by setting `ttlSecondsAfterFinished` on a Kubernetes Job or by having the VM's start script delete the VM afterwards.

#### Send a background process's output to a file

If your `spawn-runner` hook leaves a process running in the background, send that process's output to a file that the hook's user can create. For example, append `>> "$HOME/claude-runner.log" 2>&1` to the command that starts the process, ahead of any `&`. This hook line shows where the redirect goes, with `your-background-command` standing in for the command your hook backgrounds:

```bash theme={null}
your-background-command >> "$HOME/claude-runner.log" 2>&1 &
```

Without the redirect, the process writes to the hook's stdout and stderr:

* About a second after the hook exits, the orchestrator logs `exited, but a process it started still has the hook's stdout or stderr open`. From that line on, it logs up to 64 KB more of that output under `[runner:hook:spawn-runner:after-exit jti=<order id>]` and then drops the rest.
* Once the orchestrator exits, the process's writes there fail.

A runner your hook starts itself runs sessions on the orchestrator host, which holds the [environment secret](/docs/en/self-hosted-environments-deploy#harden-your-deployment).

Before v2.1.305, a hook that had exited still reached [`--hook-timeout`](/docs/en/self-hosted-environments-reference#orchestrator-cli-flags) while a process it started had the hook's stdout or stderr open, shown as:

* **Activity tab**, in a failed session's spawn error: `spawn-runner hook timed out after 60000ms`, or the last lines on the hook's stderr.
* **Orchestrator log**: `timed out after 60000ms, sending SIGTERM to process tree`.

#### Exit the hook without waiting for the runner

If every on-demand runner stops about 60 seconds after its hook starts, and your hook runs again for the same session, check whether the hook waits for the runner. The 60 seconds are the default [`--hook-timeout`](/docs/en/self-hosted-environments-reference#orchestrator-cli-flags), so if you set your own, runners stop that long after the hook starts.

A hook that starts `claude self-hosted-runner` on the orchestrator's host and waits for it, in the foreground or with `wait`, is still running when `--hook-timeout` ends. The orchestrator then stops the hook and the processes running under it, including that runner and the session's Claude process, so a turn that's still running is cut off.

* **To confirm that the timeout is what stops your runners**: look in the orchestrator's log for `timed out after 60000ms, sending SIGTERM to process tree` on every spawn request. The `60000` is your `--hook-timeout` in milliseconds.
* **To fix it**: have the hook submit the runner to your platform and exit 0. If you raise `--hook-timeout` instead, the runner only stops later.

#### Keep transient failures retryable in a shell hook

In a shell hook that uses `set -e`, a failure that a retry could have cleared can block the session. The hook stops at the failing command and exits with that command's own status, and the orchestrator applies the exit-code contract to that status. Many failures return a status of 2 or higher, such as `127` when a command isn't installed and `22` from `curl --fail` on an HTTP error, so they block the session at its first failure.

A session the hook has already blocked stays blocked until a user sends it a new message or an [Owner](/docs/en/cloud-environments#organization-shared-environments) selects **Retry** on it in the environment's **Activity** tab.

To turn such a failure into exit 1 instead, put these lines directly below the hook's `#!` line, above anything that can fail:

```bash theme={null}
set -e
PERMANENT=; permanent() { printf '%s\n' "$*" >&2; PERMANENT=1; exit 2; }
trap 'rc=$?; [ "$rc" -eq 0 ] || [ -n "${PERMANENT:-}" ] || exit 1' EXIT
```

These lines change how the rest of the hook behaves, so check it for each of these patterns after you add them:

* **Bare `exit 2` or higher**: with the trap set, it becomes exit 1. For an error that no retry can fix, call `permanent` with the reason instead, such as `permanent "namespace claude-runners does not exist"`. Call it in the main shell, not inside `$( )`, `( )`, or a pipe.
* **`exec`**: don't start the hook's last command with `exec`, because `exec` replaces the shell and the trap doesn't run.
* **Second `EXIT` trap**: a second `trap ... EXIT` replaces the first, so merge the two into a single trap. Put your cleanup commands directly after `rc=$?;` and end each with `|| true;`. Cleanup then runs on failure as well as on success, and a failing cleanup command doesn't set the hook's exit status. This merged trap shows the shape, with `your-cleanup-command` standing in for your own:

  ```bash theme={null}
  trap 'rc=$?; your-cleanup-command || true; [ "$rc" -eq 0 ] || [ -n "${PERMANENT:-}" ] || exit 1' EXIT
  ```
* **Commands that are allowed to fail**: if the hook didn't use `set -e` before, it now stops at the first command that returns non-zero, such as a lookup that finds nothing. If the hook acts on the result, make that command the condition of an `if`. If it ignores the result, follow the command with `|| true`.
* **The command that submits the workload**: don't follow it with `|| true`. With `|| true`, the hook exits 0 even when your platform refuses the submit, for example over quota, and the session waits for a runner that was never started.

  Name the workload after `CLAUDE_RUNNER_ORDER_ID`, as [the hook's first rule](#the-spawn-runner-hook) says. An already-exists answer is then a redelivery of the same request, so treat that answer alone as success. For anything else, print the answer to stderr and exit 1, or call `permanent` if no retry can fix it. This example does that for `kubectl create`, with a `job.yaml` that holds only the workload:

  ```bash theme={null}
  if ! out=$(kubectl create -f job.yaml 2>&1); then
    case "$out" in
      *AlreadyExists*) ;;
      *) printf '%s\n' "${out:-kubectl create failed}" >&2; exit 1 ;;
    esac
  fi
  ```

  The orchestrator's log then shows that message. If the hook creates other objects, name each after the order ID, give it its own command, and treat its already-exists answer as success in the same way. For an object that holds a secret, print a fixed message in place of the command's output.

To confirm the trap works, add a line directly below the `trap` line that calls a command that doesn't exist, such as `no-such-command`. Run the hook file from your shell and check that `echo $?` prints `1`, then remove the line.

#### Find out why a spawn request was sent

Your hook receives the reason for each spawn request in `CLAUDE_RUNNER_SPAWN_REASON`, so you can log why the hook ran, together with `CLAUDE_RUNNER_SESSION_UUID`. Requires Claude Code v2.1.318 or later on the orchestrator. Read it as `"${CLAUDE_RUNNER_SPAWN_REASON:-}"`, because it can be unset, and start the runner whatever the value is. If your hook branches on it, keep a default branch, because Anthropic can add values.

To find the reason for earlier requests, search the log of every orchestrator replica for `session=` and the session's `CLAUDE_RUNNER_SESSION_UUID`, not its `session_...` ID. The `ok session=` and `nack session=` lines show the value of `CLAUDE_RUNNER_SPAWN_REASON` after `reason=`, or `reason=-` if it was unset:

* **`[runner:orchestrator] ok session=`**: the hook exited 0
* **`[runner:orchestrator] nack session=`**: the orchestrator is reporting a failed spawn request to Anthropic

Each value gives only the last cause that Anthropic recorded for the session, not its history:

| Value | What happened | What to check |
| :- | :- | :- |
| `session_created` | This is the first spawn request for a new session | Nothing. Don't rely on it to spot a session's first request, because the first request your hook sees can carry `runner_lost` after a fixed-fleet or standby runner held the session. |
| `no_runner_registered` | No runner registered for the previous request within `--expected-spawn-seconds`, and Anthropic recorded no failure report for it | `stop: no nack for session=` or `nack failed session=` among the session's earlier lines means that no failure report was recorded. Read any hook error before it, and if the orchestrator was stopping, see [Stop or restart the orchestrator](#stop-or-restart-the-orchestrator). After an `ok session=` line, check that its runner started and registered within `--expected-spawn-seconds`. If no replica logged the request, check your orchestrators for restarts and `poll failed` lines. |
| `hook_failed` | Your orchestrator reported that the previous request failed and can be retried, for example because your hook exited 1 or was still running when `--hook-timeout` ended. The value is the same when your orchestrator returns a request to Anthropic without running the hook, for example while the orchestrator is stopping. | Find the session's last `[runner:orchestrator] nack session=` or `stop: handing back session=` line before this request. The spawn error that the orchestrator sent follows the `reason=` value and can continue onto the following lines. A `handing back session=` line means that the orchestrator was stopping and didn't run the hook, so the hook has nothing to fix. |
| `runner_lost` | The runner that held the session stopped reporting to Anthropic, deregistered, or was deleted | Find what stopped the runner or cut it off from Anthropic, such as a node eviction, an out-of-memory kill, a spot reclaim, or your own rollout or scale-down |
| `runner_reported_failure` | The previous runner reported that the session failed on it, for example during checkout | Read the previous runner's log. If many sessions get this value, check the image and the repository setup. |
| `resumed` | The session was paused and now needs a runner again. For example, its runner released it under [`--release-idle-session-min`](#make-on-demand-runners-exit-when-idle), and later it received a new message. | Nothing |
| `requeued` | The session was put back in the queue, for example when an Owner selected **Retry** or a blocked session received a new message | If the same session keeps getting this value, read the error on its `nack session=` lines. If its hook exited 0, read the runner's log. |
| `server_retry` | Anthropic gave up on the previous request or on starting the session on its runner, and is retrying. Your hook didn't fail. | Nothing for a single request. If the value keeps appearing, on one session or across many, report it to [your Anthropic account team](/docs/en/self-hosted-environments-deploy#report-an-issue). |
| `prewarm` | This is a pre-warming request, with no session yet | Nothing |

### Stop or restart the orchestrator

To stop or restart the orchestrator without cutting off running `spawn-runner` hooks, start it with [`--shutdown-drain-sec`](/docs/en/self-hosted-environments-reference#orchestrator-cli-flags). On `SIGTERM` it then gives running hooks up to the number of seconds you set to finish. To choose the value and set up your process supervisor to match, see [Size `--shutdown-drain-sec` and the orchestrator's stop timeout](#size-shutdown-drain-sec-and-the-supervisors-stop-timeout-for-the-orchestrator).

This start command allows 70 seconds:

```bash theme={null}
claude self-hosted-runner orchestrator \
  --environment-secret-file /etc/claude/environment-secret \
  --hooks-dir /etc/claude/hooks \
  --shutdown-drain-sec 70
```

The orchestrator exits once the poll already sent and every hook have finished. When the `--shutdown-drain-sec` seconds are up, hooks still running get `SIGTERM` and the orchestrator exits. A second `SIGTERM` or any `SIGINT` does the same without waiting. The log line containing `[runner:orchestrator] stop summary:` counts hooks and spawn requests by how each one ended.

If you send `SIGTERM` or `SIGINT` to an orchestrator without `--shutdown-drain-sec`, each running hook gets `SIGTERM` immediately, and Anthropic isn't told that the hook was stopped. A session whose runner didn't get started can then sit in the queue until Anthropic [re-requests it](#the-spawn-runner-hook), which happens once `--expected-spawn-seconds` has passed, 120 seconds by default.

> [!NOTE]
>
> `--shutdown-drain-sec` requires Claude Code v2.1.299 or later. An older version exits at startup with `error: unknown flag --shutdown-drain-sec`.

#### Size `--shutdown-drain-sec` and the orchestrator's stop timeout

At default settings, use [`--shutdown-drain-sec 70`](/docs/en/self-hosted-environments-reference#orchestrator-cli-flags) with a stop timeout of 85 seconds, meaning `terminationGracePeriodSeconds: 85` on Kubernetes or `TimeoutStopSec=85` under systemd. If you changed `--hook-timeout`, scale both:

* **`--shutdown-drain-sec`**: at least `--hook-timeout` plus 10 seconds, so a hook that started right before `SIGTERM` can still finish
* **Stop timeout**: at least `--shutdown-drain-sec` plus 15 seconds. The orchestrator logs this figure at startup: look for the line that contains `shutdown drain:`.

Have your process supervisor send a single `SIGTERM`, to the orchestrator process alone, because a second one cuts the `--shutdown-drain-sec` wait short. If you leave systemd's default [`KillMode=control-group`](/docs/en/self-hosted-environments-deploy#what-reaches-a-running-post-session-hook) in place, the hooks get `SIGTERM` too, and a hook can die before it submits its workload. Before you change `KillMode`, check how your `spawn-runner` hook starts runners:

* **If your hook submits its workload to a platform and exits**: run the orchestrator as the unit's main process and set `KillMode=mixed`, which sends `SIGTERM` to that process alone.
* **If your hook starts runners as processes in the orchestrator's own unit**: `KillMode=mixed` sends those runners no `SIGTERM`. Instead systemd later sends them `SIGKILL`, so they exit without draining their sessions or running their `post-session` hook.

### Serve orchestrator health endpoints on loopback only

To serve the orchestrator's [`/healthz`](/docs/en/self-hosted-environments-reference#health-endpoint) and [`/metrics`](/docs/en/self-hosted-environments-reference#prometheus-metrics) endpoints on `127.0.0.1` only, start it with the [`--health-host 127.0.0.1`](/docs/en/self-hosted-environments-reference#orchestrator-cli-flags) flag. Both endpoints answer without credentials, and by default the orchestrator serves them on every network interface. If you set the flag, a process that shares the orchestrator's loopback interface, such as another container in its pod, can still read them.

Clients that connect to the health port over the network stop working, so check each one before you set the flag, starting with Prometheus and your Kubernetes probes:

* **Prometheus**: if Prometheus scrapes the orchestrator from another pod or host, leave the flag unset and limit access to the health port with your own network controls.
* **Kubernetes probes**: replace `httpGet` and `tcpSocket` probes of the health port with `exec` probes that request `127.0.0.1`. Kubernetes restarts a container whose liveness probe fails.

The following `exec` liveness probe runs `curl` in the orchestrator's container to request `/healthz` on port `8080`, the `--health-port` default, so your image needs `curl`:

```yaml theme={null}
livenessProbe:
  exec:
    command: ["curl", "-fsS", "--noproxy", "*", "127.0.0.1:8080/healthz"]
```

Keep the `--noproxy "*"` option so that `curl` ignores proxy variables such as `http_proxy`.

## Send model requests to Bedrock or Agent Platform

If your organization needs model requests to go through its own AWS or Google Cloud account, configure the runner for [Amazon Bedrock](/docs/en/amazon-bedrock) or [Google Cloud's Agent Platform, formerly Vertex AI](/docs/en/google-vertex-ai). Sessions that the runner starts then call the model in your cloud account, with your cloud credentials.

The runner still polls Anthropic for sessions, and each session still sends its event stream to `api.anthropic.com`. The event stream carries prompts, responses, and tool results. The plan requirement and the Zero Data Retention exclusion in [Availability and limitations](/docs/en/self-hosted-environments#availability-and-limitations) still apply.

Sessions are routed to an environment, not to a runner, and a requeued or resumed session can run on a different runner. Configure every runner in the environment the same way. Before you start, read [what differs on these providers](#what-differs-from-sessions-on-the-anthropic-api).

**1. Prepare the cloud account and your egress rules**

Set up model access, a narrowly scoped policy or role, and network access:

* **Amazon Bedrock**: [submit use case details](/docs/en/amazon-bedrock#1-submit-use-case-details), then create the policy in [IAM configuration](/docs/en/amazon-bedrock#iam-configuration), limiting `bedrock:InvokeModel` and `bedrock:InvokeModelWithResponseStream` to the inference profiles your sessions use and the foundation models behind them
* **Agent Platform**: [enable the API](/docs/en/google-vertex-ai#1-enable-agent-platform-api) and [request model access](/docs/en/google-vertex-ai#2-request-model-access), then create the custom role that [IAM configuration](/docs/en/google-vertex-ai#iam-configuration) describes, with only `aiplatform.endpoints.predict`
* **Egress**: allow your provider's endpoints through your egress rules. See [Network requirements](/docs/en/self-hosted-environments-deploy#network-requirements). If sessions can't reach them, Claude Code can keep retrying for hours before the session shows an error.

**2. Give sessions narrowly scoped credentials**

Attach the policy or role from step 1 to an identity that can do nothing else. For the methods Claude Code accepts, see [Configure AWS credentials](/docs/en/amazon-bedrock#2-configure-aws-credentials) and [Configure GCP credentials](/docs/en/google-vertex-ai#3-configure-gcp-credentials).

> [!WARNING]
>
> Anyone who can get code to run in a session, including through prompt injection, can use these credentials at your cost for as long as the credentials are valid. Claude Code runs inside the session, so the credential it calls the model with has to be readable there.
>
> The shell commands Claude runs, your [Claude Code hooks](/docs/en/hooks), and stdio MCP servers inherit the session's environment and run as the same user as Claude Code. As a result, they can read credential variables and credential files.
>
> When you [harden your deployment](/docs/en/self-hosted-environments-deploy#harden-your-deployment), you keep host credentials out of sessions, but you can't keep this credential out. Give the identity behind it nothing beyond the policy or role from step 1.

Check the method you choose against these runner behaviors:

* **Metadata endpoint**: if you deny sessions the [cloud metadata endpoint](/docs/en/self-hosted-environments-deploy#harden-your-deployment) outright, credentials served from it, such as an instance profile, don't reach Claude Code either. A file-based web identity, such as IAM Roles for Service Accounts (IRSA) on Amazon EKS or a Workload Identity Federation credential file, doesn't depend on it.
* **Renewal**: a session can outlive a credential, so use a method that renews itself, such as a file-based web identity
* **Wrapper script**: credential values your [wrapper script](#provision-credentials-scoped-to-the-session-creator) exports aren't renewed while Claude Code runs, so for a long session, use a method that renews itself. Claude Code reads AWS credentials from its environment, so if your wrapper already exports AWS credentials for other work, Claude Code can sign model requests with them.

**3. Set one provider's variables in the runner's environment**

Set exactly one provider's variables where you set the runner's other environment variables, such as the container spec or service unit, then restart the runner. The examples show them as shell exports. With [on-demand runners](#on-demand-runners), set them on the workload your `spawn-runner` hook starts.

Start these runners with [`--confine-repo-settings enforce`](/docs/en/self-hosted-environments-deploy#harden-your-deployment). It refuses sessions on repositories whose committed settings it flags, so run in the default `warn` mode first and clear what it logs.

> [tab] Amazon Bedrock
>
> Replace the region with your own:
>
> ```bash theme={null}
> export CLAUDE_CODE_USE_BEDROCK=1
> export AWS_REGION=us-east-1
> ```
>
> For how Claude Code resolves the region, see [Configure Claude Code](/docs/en/amazon-bedrock#3-configure-claude-code). For which inference profile prefix Claude Code uses for your region, see [Cross-region inference profile prefixes](/docs/en/amazon-bedrock#cross-region-inference-profile-prefixes).

> [tab] Google Cloud's Agent Platform
>
> Replace the region and project ID with your own:
>
> ```bash theme={null}
> export CLAUDE_CODE_USE_VERTEX=1
> export CLOUD_ML_REGION=global
> export ANTHROPIC_VERTEX_PROJECT_ID=YOUR-PROJECT-ID
> ```
>
> To choose a region, see [Region configuration](/docs/en/google-vertex-ai#region-configuration).

**4. Check that the variables reached a session**

Your own shell on the host is a different process, so check from inside a session. Start one in the environment and ask Claude to run this command:

```bash theme={null}
env | grep -E 'CLAUDE_CODE_USE_(BEDROCK|VERTEX)'
```

A line that sets `CLAUDE_CODE_USE_BEDROCK` or `CLAUDE_CODE_USE_VERTEX` to `1` means the variable reached the session. If both appear, Claude Code uses Amazon Bedrock. No output means neither reached it.

The command shows configuration, not traffic. To confirm the requests themselves, look for them in your cloud account's own metrics or request logs. If the first message fails instead, see troubleshooting for [Amazon Bedrock](/docs/en/amazon-bedrock#troubleshooting) or [Agent Platform](/docs/en/google-vertex-ai#troubleshooting).

### What differs from sessions on the Anthropic API

A session that sends model requests to Amazon Bedrock or Google Cloud's Agent Platform differs from a session on the Anthropic API in these ways:

* **Policy from claude.ai**: [server-managed settings](/docs/en/server-managed-settings) don't reach these sessions. Neither do the organization policies an Owner sets in Claude Code admin settings, so Claude Code doesn't enforce them inside the session. Put the rules you rely on in the runner image's [managed settings file](/docs/en/managed-settings#delivery-mechanisms).
* **Account skills and plugins**: these sessions don't download the skills or plugins enabled for a person's claude.ai account. See [How each session's config is assembled](#how-each-session’s-config-is-assembled).
* **Files**: files that developers attach to a session in claude.ai or the mobile or desktop app don't reach it, and Claude can't send files back with the [`SendUserFile` tool](/docs/en/tools-reference). Put input files in the repository or on the runner instead.
* **Model selection**: Anthropic's control plane sends each session's model, and when a session starts without one, Claude Code uses its default for the provider. You can't choose the model with `ANTHROPIC_MODEL` or `ANTHROPIC_DEFAULT_MODEL` in the runner's environment, but you can pin what an alias resolves to:
  * **`ANTHROPIC_MODEL` and `ANTHROPIC_DEFAULT_MODEL`**: the runner removes them from the environment it passes to sessions, even though the provider pages' examples set `ANTHROPIC_MODEL`.
  * **Per-family pinning variables**: the variables in Pin model versions for [Amazon Bedrock](/docs/en/amazon-bedrock#4-pin-model-versions) and [Agent Platform](/docs/en/google-vertex-ai#5-pin-model-versions) do reach sessions. They decide what an alias such as `opus` resolves to, not what a full model ID resolves to.
* **Models your account doesn't serve**: a session can fail on a message with an error that names the model. Enable the models your developers can choose, the background model described in Pin model versions, and the classifier model that [auto mode](/docs/en/permission-modes#enable-auto-mode-on-bedrock-agent-platform-or-foundry) uses. On Amazon Bedrock, allow each of them in your policy.
* **Web search**: [web search](/docs/en/tools-reference#websearch-tool-behavior) isn't available on Amazon Bedrock. For other capabilities that differ by provider, see [CLI capabilities that vary by provider](/docs/en/feature-availability#cli-capabilities-that-vary-by-provider).

## MCP servers

To make [MCP servers](/docs/en/mcp) available in every session, add them at image build time with the same `claude mcp add` command used on a desktop install. If your runner is a bare process rather than a container, run the same command as the runner's user on the host, then restart the runner: it reads host config once at startup. The `--scope user` flag is required; the default local scope writes under a per-directory key that the runner doesn't seed into sessions. For example, in your Dockerfile:

```dockerfile theme={null}
RUN claude mcp add --scope user sidecar -- /usr/local/bin/mcp-sidecar
RUN claude mcp add --scope user --transport http internal http://mcp-gateway.svc.cluster.local:8080
```

The runner snapshots the host's config once at startup. The snapshot captures the `mcpServers` key from the host's `.claude.json`, which lives next to rather than inside `~/.claude/`, and the runner seeds only that key into each session's isolated config; account state and project history are dropped. To confirm the servers reached sessions, start a session on the environment and ask Claude to list its MCP tools; the runner also logs a startup warning for any captured entry whose `type` it doesn't recognize and drops the entry, so you can see why that server is missing from sessions. When `SELF_HOSTED_RUNNER_HOST_CONFIG_DIR` is set, the runner reads `.claude.json` from that directory instead, so pointing the variable at an empty directory disables MCP seeding too.

Claude Code also loads MCP servers from other sources:

* The enterprise-scope [managed MCP file](/docs/en/managed-mcp) at its standard system path: `/etc/claude-code/managed-mcp.json` on Linux runner hosts, `/Library/Application Support/ClaudeCode/managed-mcp.json` on macOS hosts. See [exclusive control with managed-mcp.json](/docs/en/managed-mcp#exclusive-control-with-managed-mcp-json) for the precedence rules.

  When this file is on the runner host, Claude Code skips the MCP servers Anthropic's control plane delivers, including claude.ai connectors, apart from [a few exceptions](/docs/en/managed-mcp#exclusive-control-with-managed-mcp-json). To see which it skipped, look for a warning on the session child's stderr, which the runner records at the `debug` log level.

  Before v2.1.229, those sessions exited at startup with `You cannot dynamically configure MCP servers when an enterprise MCP config is present`.
* The [`managedMcpServers`](/docs/en/settings-reference#managedmcpservers) key in [managed settings](/docs/en/managed-settings) on the runner host: provides HTTP and SSE servers without taking exclusive control, so servers from the other sources still load. Requires Claude Code v2.1.259 or later.
* `<repo>/.mcp.json`: project scope. Outside a [project](/docs/en/claude-projects#what-threads-pick-up-from-your-repositories) thread, commit the file to the repository, and its servers are auto-approved in cloud sessions. In a session with several repositories, [at most one repository's file loads](#repository-settings-in-sessions-with-several-repositories). With [`--trust-workspace false`](/docs/en/self-hosted-environments-reference#runner-cli-flags), sessions skip the file's servers unless settings the repository doesn't commit approve them, such as [`enabledMcpjsonServers`](/docs/en/settings-reference#enabledmcpjsonservers) in the host's `~/.claude/settings.json`. Requires Claude Code v2.1.319 or later.
* A [`--mcp-config`](/docs/en/cli-reference#cli-flags) file from your wrapper script: append the flag after `"$@"`, as in `exec "$CLAUDE_RUNNER_CLAUDE_BIN" "$@" --mcp-config /etc/claude/mcp.json`. To keep that file's servers running when the session's delivered servers are updated mid-session, have your wrapper pass the [full environment](#wrapper-scripts) to the child, as `exec` does. Before v2.1.299, the stdio, HTTP, and SSE servers in that file shut down at the first such update that didn't name them.

When connector delivery is enabled for your organization, Anthropic's control plane delivers the connectors you've configured on claude.ai to interactively-created sessions through server-provided MCP configuration, routed through `api.anthropic.com`. Sessions created programmatically, such as [CLI dispatches](/docs/en/self-hosted-environments-testing#run-the-test-loop), don't receive connector delivery; give them MCP servers through any of the other sources this section lists instead. The child's OAuth token doesn't carry a scope for fetching connectors directly, so the child doesn't attempt that fetch itself; delivery is server-driven.

> [!NOTE]
>
> In a session that received a connector, a server of the same name from the host's `.claude.json` or a repository's `.mcp.json` isn't connected. To use both, give your server a different name.

`settings.json` doesn't carry MCP server definitions, and there is no top-level `mcpServers` field in the settings schema. In managed settings, provide servers with the [`managedMcpServers`](/docs/en/settings-reference#managedmcpservers) key instead.

Sessions inherit the runner's environment, so set [`ENABLE_TOOL_SEARCH`](/docs/en/mcp#scale-with-mcp-tool-search) there to control MCP tool search for every session a runner spawns; the MCP page covers the values.

### Wait for MCP servers before the first turn

A self-hosted session waits briefly for MCP servers that are still connecting, at two separate points. A server that misses a wait has its tools missing when the first turn starts, and they become available later with no action on your part. The two waits are:

* **Session startup**: before the tool list is first taken, the session waits up to 5 seconds by default for an HTTP or SSE server whose entry sets [`alwaysLoad: true`](/docs/en/mcp#exempt-a-server-from-deferral), or for all servers when you set [`MCP_CONNECTION_NONBLOCKING=0`](/docs/en/env-vars) in the runner's environment. HTTP and SSE servers otherwise connect in the background. While the session waits here, it's slower to initialize. [`MCP_CONNECT_TIMEOUT_MS`](/docs/en/env-vars) changes the 5-second default.
* **First turn**: after the message arrives, the first turn waits up to 2 seconds for stdio servers that are still connecting. While the session waits here, the first reply is slower. To change how long this wait lasts, set [`CLAUDE_CODE_MCP_STARTUP_WAIT_MS`](/docs/en/env-vars) in the runner's environment. It doesn't change which servers the wait covers. Requires Claude Code v2.1.274 or later.

`claude mcp add` has no `alwaysLoad` flag. To set the key, add the server with `claude mcp add-json` instead, which takes it in the server's JSON and writes it to `.claude.json`. In your Dockerfile:

```dockerfile theme={null}
RUN claude mcp add-json core '{"type":"http","url":"https://mcp.example.com/mcp","alwaysLoad":true}' --scope user
```

If a server's tools don't appear on later turns either, check whether the server reached the session at all, as [MCP servers](#mcp-servers) describes.

### Turn off built-in session tools

Anthropic's control plane attaches its own MCP server, named Claude Code Remote, to cloud sessions. Claude uses the server's tools to create [cloud scheduled tasks](/docs/en/routines), start and steer other cloud sessions, attach more repositories, and follow pull request activity.

To turn off the whole server, add a [server-level deny rule](/docs/en/permissions#mcp) to your settings. The control plane registers the server under one of three names, depending on how the session was created. Claude Code matches the name in a rule exactly, including case, so write the rule once per name as shown:

```json theme={null}
{
  "permissions": {
    "deny": [
      "mcp__Claude_Code_Remote",
      "mcp__claude-code-remote",
      "mcp__bf7c680d-5fdc-5ef4-b4a0-abadb619bf0a"
    ]
  }
}
```

A rule that names the whole server covers tools the server gains later too. To turn off one tool and keep the rest, append two more underscores and the tool name to each rule, as in `mcp__Claude_Code_Remote__add_repo`. To block the server from connecting at all rather than removing its tools, add the three names without the `mcp__` prefix as `serverName` entries under [`deniedMcpServers`](/docs/en/managed-mcp#policy-based-control-with-allowlists-and-denylists) instead.

Put the rules in [server-managed settings](/docs/en/server-managed-settings) to reach sessions with no change to the runner, or in `~/.claude/settings.json` on the runner. On a runner that [sends model requests to Bedrock or Agent Platform](#send-model-requests-to-bedrock-or-agent-platform) or serves Claude Tag channel sessions, use that file, because server-managed settings don't reach those sessions. [Permissions and tool approval](#permissions-and-tool-approval) explains how settings on the runner reach sessions.

To confirm the rules took effect, start a session on the environment and ask Claude to list its MCP tools. Claude Code removes a denied tool from Claude's context, so the denied tools are absent from its answer.

> [!NOTE]
>
> If you block the `claude-code-remote` server with a `managed-mcp.json` file, the `disableSideloadFlags` setting, or an `allowedMcpServers` list, new sessions still load its repository tools. These can include `add_repo`, `check_repo_access`, `list_repos`, and `register_repo_root`. To remove them, add the deny rules in this section. Requires Claude Code v2.1.301 or later.

## Prompt sessions to push their work

Anthropic-hosted sessions run a [`Stop` hook](/docs/en/hooks#stop), the Claude Code hook that runs when Claude finishes responding, that prompts Claude to commit and push its work. The runner doesn't install one. Without it, a session that ends with uncommitted changes leaves that work only on the runner's disk, and the **Create PR** button in claude.ai/code stays inactive until the branch exists on the remote.

The reference implementation below has two parts. Merge the settings block into `~/.claude/settings.json` on the runner host, which the runner seeds into every session, and save the script as `~/.claude/hooks/stop-hook-nudge.sh` on the runner host and make it executable:

```json theme={null}
{
  "hooks": {
    "Stop": [
      {
        "hooks": [
          {
            "type": "command",
            "timeout": 10,
            "command": "\"$CLAUDE_CONFIG_DIR/hooks/stop-hook-nudge.sh\""
          }
        ]
      }
    ]
  }
}
```

```sh theme={null}
#!/bin/sh
# Stop-hook reference implementation for self-hosted runners.
#
# Nudges Claude once per turn if the project directory has uncommitted
# changes OR unpushed commits, so work isn't lost when an idle session
# is released and so the "Create PR" button on claude.ai/code lights up.
#
# Runner-level (no repo changes): drop this file at ~/.claude/hooks/ on
# the runner host and merge the accompanying Stop-hook settings block
# into ~/.claude/settings.json — the runner seeds both into every session.
# Repo-level alternative: commit to <repo>/.claude/hooks/ and change the
# settings.json command path to $CLAUDE_PROJECT_DIR/.claude/hooks/.
#
# stdin: hook JSON payload (see https://code.claude.com/docs/en/hooks)
# stdout: {"decision":"block","reason":"..."} to nudge, or nothing to allow stop.

# Re-entry guard: the harness sets stop_hook_active=true when re-invoking
# the Stop hook after a block. Bail so we only nudge once per turn. The
# harness emits compact JSON (no space after the colon), which this
# pattern relies on; use jq if you need a whitespace-tolerant check.
in=$(cat)
case "$in" in *'"stop_hook_active":true'*) exit 0 ;; esac

d="$CLAUDE_PROJECT_DIR"

# Hardening: this script runs outside Claude Code's Bash sandbox, so its git
# calls skip some features that can start a program named in the checkout's
# git settings. They don't skip them all, so don't count on the sandbox alone.
GIT_OPTIONAL_LOCKS=0
export GIT_OPTIONAL_LOCKS
git() { command git -c core.fsmonitor= -c core.hooksPath=/dev/null "$@"; }

# Not a git repo → nothing to nudge.
git -C "$d" rev-parse --git-dir >/dev/null 2>&1 || exit 0

# No remote → "push to the remote" is unsatisfiable; bail.
[ -z "$(git -C "$d" remote 2>/dev/null)" ] && exit 0

# Uncommitted changes (staged, unstaged, or untracked). Exclude .claude/
# entirely — operator-seeded settings and CLI-written runtime state
# (scheduler lock, worktrees, routine state) live there and neither is
# "uncommitted work" the model needs to push.
s=$(git -C "$d" status --porcelain --ignore-submodules=dirty -- . ':(exclude).claude/' 2>/dev/null)
if [ -n "$s" ]; then
  printf '{"decision":"block","reason":"There are uncommitted changes in the repository. Please commit and push these changes to the remote branch."}'
  exit 0
fi

# Unpushed commits. Count commits on HEAD not reachable from any
# remote-tracking ref or FETCH_HEAD. This works uniformly for:
#   - init+fetch checkouts (runner default: only FETCH_HEAD exists)
#   - clone-based checkouts (origin/* exist)
#   - the runner default: the child starts on the session's outcome
#     branch, which the runner creates after checkout
#   - detached HEAD, when a custom setup skips that branch creation
# With no reference point at all (never fetched), stay silent rather
# than false-positive on a read-only turn.
base=""
git -C "$d" rev-parse --verify -q FETCH_HEAD >/dev/null && base="FETCH_HEAD"
if [ -z "$base" ] && [ -z "$(git -C "$d" for-each-ref --count=1 refs/remotes/origin 2>/dev/null)" ]; then
  exit 0
fi
# shellcheck disable=SC2086  # $base is either "" or "FETCH_HEAD", intentional word-split
unpushed=$(git -C "$d" rev-list HEAD --not $base --remotes=origin --count 2>/dev/null) || unpushed=0
if [ "$unpushed" -gt 0 ]; then
  # The branch name is not trusted text, so the message leaves it out.
  # $unpushed is a count from git rev-list, or 0.
  # With -q, symbolic-ref exits 1 on a detached HEAD.
  git -C "$d" symbolic-ref -q HEAD >/dev/null 2>&1
  if [ $? -eq 1 ]; then
    printf '{"decision":"block","reason":"There are %s unpushed commit(s) on a detached HEAD. Please create a branch and push it to the remote repository."}' "$unpushed"
  else
    printf '{"decision":"block","reason":"There are %s unpushed commit(s) on the branch checked out in the project directory. Please push these changes to the remote repository."}' "$unpushed"
  fi
  exit 0
fi

exit 0
```

The hook prompts Claude to commit and push before the session ends, and stays silent when the directory isn't a git repository or has no remote. For a session with several repositories, see [what `$CLAUDE_PROJECT_DIR` names](#repository-settings-in-sessions-with-several-repositories).

The Stop hook only prompts Claude. For the commit and push to work, set up:

* **A git identity**: set `user.name` and `user.email` in your runner image, or start the runner with [`--configure-git`](/docs/en/self-hosted-environments-deploy#let-the-runner-configure-git)
* **Push credentials**: use [Anthropic-managed git](/docs/en/self-hosted-environments-deploy#use-the-anthropic-git-proxy), or supply credentials as [Ship git config in your image](/docs/en/self-hosted-environments-deploy#ship-git-config-in-your-image) describes
* **For resumed sessions**: set [`--push-outcome-on-release`](/docs/en/self-hosted-environments-reference#runner-cli-flags) on every runner in the environment. A resumed session then starts from the commits that Claude pushed to the session's branch. For the flag's limits, see [Resumed sessions lose unpushed work](/docs/en/self-hosted-environments-deploy#resumed-sessions-lose-unpushed-work). Behind a self-hosted Agent Proxy, see [Git and GitHub limits behind a self-hosted Agent Proxy](/docs/en/self-hosted-agent-proxy-deploy#git-and-github-limits-behind-a-self-hosted-agent-proxy) before you set the flag.

The Stop hook prompts at most once per turn. If the commit or push fails, the turn still ends. Look for git's error in the session and fix what it names.

On a large checkout, raise `timeout` in the Stop hook settings and restart the runners. The script's `git status` skips `core.fsmonitor`, so it can take longer than the 10 seconds set there. A hook that times out ends the turn with no prompt.

### Submodules and the Stop hook

The Stop hook checks which commit each submodule is on, not the files inside it:

* **A new commit in a submodule**: Claude is prompted until the parent repository records it, even if `.gitmodules` sets `ignore = all` for that submodule
* **Uncommitted files in a submodule**: Claude isn't prompted, so that work stays only on the runner's disk
* **Unpushed commits in a submodule**: the Stop hook doesn't check whether they're pushed, so the parent can point at a commit that nobody else can fetch

### Replace an earlier copy of the Stop hook script

Search your copy of `stop-hook-nudge.sh` for the text `checked out in the project directory`. If the text is missing, replace that earlier copy now with the [current script](#prompt-sessions-to-push-their-work) wherever you installed it, then restart the runners. Keep your Stop hook settings, except to raise `timeout` on a large checkout.

If your checkouts have submodules, check [how the current script treats them](#submodules-and-the-stop-hook). Any prompt about uncommitted files in a submodule stops after you replace the script.

> [!WARNING]
>
> Hooks run outside the [Bash sandbox](/docs/en/sandboxing), so the current script's git calls skip some git features that can start a program named in the checkout's git settings. They don't skip them all. Don't count on the sandbox alone, and isolate sessions as [Harden your deployment](/docs/en/self-hosted-environments-deploy#harden-your-deployment) describes.

## Permissions and tool approval

A self-hosted session has no terminal attached, so an unanswered permission prompt stalls the turn until the user responds in the UI.

Anthropic's control plane sends each session's tool list and permission rules with the work payload. The default configuration pre-approves routine tool calls, including `Bash`. In Accept edits mode, Claude can also [make most file edits](/docs/en/permission-modes#switch-permission-modes) in most cloud sessions without asking. A call that nothing pre-approves prompts through the session UI.

### Pin a permission mode from your wrapper

> [!NOTE]
>
> Only pin auto mode on an environment whose session containers run with [default-deny network egress](/docs/en/self-hosted-environments-deploy#default-deny-egress) and the rest of the [hardening section](/docs/en/self-hosted-environments-deploy#harden-your-deployment) in place. Routine tool calls, including `Bash` network requests, run without a human in the loop on both the default pre-approved tool set and in auto mode, so the network boundary is what limits where those calls can reach.

To start sessions in [auto mode](/docs/en/permission-modes#eliminate-prompts-with-auto-mode) until claude.ai/code or another client sets a permission mode for them, pin it from your wrapper script or [`command` hook](#command). The runner invokes the wrapper with its own flags as arguments, and Claude Code applies the last `--permission-mode` on the command line, so append yours after `"$@"`:

```bash theme={null}
#!/bin/bash
exec "$CLAUDE_RUNNER_CLAUDE_BIN" "$@" --permission-mode auto
```

Once a client sets a mode, your appended mode no longer applies, even after the session restarts on the runner. claude.ai/code, for example, sets one with the session's first message when its mode dropdown shows Auto, or when someone picked a mode there.

In auto mode, a classifier model reviews actions before they run and blocks the ones it rejects. A call that a [deny rule](/docs/en/permissions#manage-permissions) blocks stays blocked in every mode.

### Pre-approve specific tools

To pre-approve specific tools, append `--allowed-tools` with your rules after `"$@"` in your wrapper script, for example `--allowed-tools "Bash(bazel *) Bash(yarn *) mcp__internal__*"`. List flags such as `--allowed-tools` and `--disallowed-tools` accumulate across occurrences rather than overriding, so your rules apply on top of any rules the control plane sends. To narrow, append `--disallowed-tools`, which denies tools even if another rule allows them.

### How each session's config is assembled

A self-hosted runner gives each session its own config directory, seeded from a snapshot of the host's `~/.claude/` that the runner captures once at startup. The `settings.json`, `CLAUDE.md`, hooks, agents, commands, and skills in your runner image apply to sessions as the user-level baseline. If you change config on a running host, the change takes effect only after you restart the runner.

Set `SELF_HOSTED_RUNNER_HOST_CONFIG_DIR` to seed from a different path, or point it at an empty directory to disable seeding.

Sessions also read these settings files:

* **Project settings**: outside a [project](/docs/en/claude-projects#what-threads-pick-up-from-your-repositories) thread, a repository-committed `.claude/settings.json` layers on top of the user-level baseline. In a session with several repositories, [at most one repository's file takes effect](#repository-settings-in-sessions-with-several-repositories).
* **Managed settings**: sessions read [`managed-settings.json`](/docs/en/settings#where-settings-live) from the standard system path in your runner image. For whether its keys apply alongside [server-managed settings](/docs/en/server-managed-settings), see [how Claude Code combines managed sources](/docs/en/managed-settings#how-claude-code-combines-managed-sources).

For the order these sources apply in, see [settings precedence](/docs/en/settings#settings-precedence).

> [!NOTE]
>
> In a [PR Steward](/docs/en/pr-steward-setup#choose-the-environment-pr-steward-runs-in) session, Claude Code loads no `CLAUDE.md` or rules file from the runner. That covers your runner image and the repository's checkout. PR Steward reads the repository's instruction files [from its default branch](/docs/en/pr-steward-pull-requests#save-pr-steward-instructions-for-everyone-in-a-repository), so put what it should follow there.

When Anthropic's control plane supplies a session with [Claude Code hooks](/docs/en/hooks), the runner installs them alongside, not over, your own configuration. Requires Claude Code v2.1.229 or later; older runners ignore supplied hooks. The supplied hooks run `python3`, so install `python3` in your [runner image](/docs/en/self-hosted-environments-deploy#build-the-runner-image).

* **Where they land**: the runner writes each supplied hook script to a reserved `hooks/.ccr-launcher/` subdirectory of the session's config directory and registers the scripts in a separate settings file it passes to the session with `--settings`, leaving the seeded `settings.json` and your own scripts at `hooks/<name>` untouched. The runner recreates the reserved subdirectory for each session and doesn't seed host content at `~/.claude/hooks/.ccr-launcher/` into sessions.
* **Who authors them**: the control plane populates the scripts from fixed constants in its own deployment, never from per-session or third-party input.
* **What still governs them**: the [managed settings Claude Code applies](/docs/en/managed-settings#how-claude-code-combines-managed-sources). If you set [`disableAllHooks`](/docs/en/settings-reference#disableallhooks) there, the supplied hooks don't run. They aren't among the categories [`allowManagedHooksOnly`](/docs/en/settings-reference#allowmanagedhooksonly) keeps loaded.

When a person starts their own session, Claude Code downloads the [skills enabled for their claude.ai account](/docs/en/skills#skills-in-cowork-and-cloud-sessions) into that session's config directory. A [cloud scheduled task](/docs/en/routines) run doesn't get its owner's skills, and a session that [sends model requests to Bedrock or Agent Platform](#send-model-requests-to-bedrock-or-agent-platform) doesn't download any. For a skill those sessions need, add it to your runner image or, outside a [project](/docs/en/claude-projects#what-threads-pick-up-from-your-repositories) thread, commit it to the repository's `.claude/skills/`.

Outside [Claude Tag](https://claude.com/docs/claude-tag/overview) sessions, a session in a self-hosted environment runs with [auto memory](/docs/en/memory#auto-memory) off by default. For instructions that should carry across sessions, use the `CLAUDE.md` in your runner image or in the repository.

The runner's snapshot of the host's `~/.claude/` leaves out the `projects/` directory. Auto memory's default storage location is under that directory. If you put memory files there, the runner doesn't seed them into sessions, and they don't turn auto memory on.

#### Seed from a Kubernetes ConfigMap or Secret

To seed sessions from a Kubernetes ConfigMap or Secret on Linux, mount it read-only at the runner's [host config directory](/docs/en/self-hosted-environments-reference#environment-variable-only-settings), `~/.claude` by default. You can also mount it at or below a Claude Code folder there, such as `hooks/` or `skills/`. Requires Claude Code v2.1.339 or later. For hook scripts, set `defaultMode: 0755` on the volume. Keep credentials out of the volume, because sessions can read its files.

> [!WARNING]
>
> Before you update to v2.1.339 or later, review any ConfigMap or Secret you mount at or below the host config directory. After you update, sessions use the settings, rules, hooks, and `env` in it. If your wrapper script or a hook copies or links files from the volume into a session's `CLAUDE_CONFIG_DIR`, have it add only the files missing there.

### Stop sessions that fail to fetch server-managed settings

To keep a session that fetches [server-managed settings](/docs/en/server-managed-settings) from starting when that fetch fails, set [`forceRemoteSettingsRefresh`](/docs/en/settings-reference#forceremotesettingsrefresh) to `true` in the [`managed-settings.json`](/docs/en/settings#where-settings-live) in your runner image. A reply from Anthropic's API that your organization has no server-managed settings counts as a successful fetch.

Before you add the key, check whether the environment runs Claude Tag channel sessions or sends model requests to Bedrock or Agent Platform:

* **Claude Tag channel sessions**: leave the key out on runners in an environment that an Owner [routes Claude Tag channels to](/docs/en/cloud-environments#set-the-environment-a-claude-tag-channel-uses). Anthropic's API refuses these sessions' request for server-managed settings, so with the key set they fail to start. Put their rules in the runner image's `managed-settings.json`, which [they still read](/docs/en/managed-settings#where-and-when-a-policy-applies). To use the key for your other sessions, run those in a separate environment.
* **Bedrock or Agent Platform**: sessions on these providers [don't fetch server-managed settings](#what-differs-from-sessions-on-the-anthropic-api), so they start whether or not you set the key. Enforce your rules from the same `managed-settings.json` instead.

This `managed-settings.json` sets the key:

```json managed-settings.json theme={null}
{
  "forceRemoteSettingsRefresh": true
}
```

Set the key in that file even if you also set it in the claude.ai admin console. A new session has no [cached copy](/docs/en/server-managed-settings#fetch-and-caching-behavior) of your server-managed settings, so if you set the key only in the console, the session doesn't have it yet. If its fetch then fails, the session runs without those settings until a later fetch succeeds.

To confirm that a failed settings fetch is why a session didn't start, look at [Claude Code's last output](#keep-stdin-and-file-descriptor-3-attached) in the session or the runner's log. It includes `Your organization requires remote managed settings to load, but they could not be loaded.`

### Repository settings in sessions with several repositories

In a thread in a [project](/docs/en/claude-projects#what-threads-pick-up-from-your-repositories), no repository's `.claude/settings.json` takes effect as project settings and no repository's `.mcp.json` or skills load, wherever the thread starts. To give those threads a skill, add it to your runner image.

In any other session with several repositories, Claude Code reads project settings from the directory the session starts in, so at most one repository's `.claude/settings.json` takes effect as project settings. A hook defined in another repository's file doesn't run, a deny rule in it doesn't apply, and its `env` isn't set.

* **`--capacity 1`, the default, with the built-in checkout**: the session starts in the first repository in its list of repositories. That repository's `.claude/settings.json` takes effect as project settings and its [`.mcp.json`](#mcp-servers) loads, and the other repositories' don't.
* **A `--capacity` above one, or a [`checkout` hook](#checkout)**: the session starts in a per-session directory that contains the checkouts. No repository's `.claude/settings.json` takes effect as project settings, no repository's `.mcp.json` loads, and [`$CLAUDE_PROJECT_DIR`](/docs/en/hooks#reference-scripts-by-path) in a hook command is that directory, not a checkout.

Each repository's `CLAUDE.md` loads wherever the session starts. Outside a project thread, its skills load too. The runner passes every repository to Claude Code as an [additional directory](/docs/en/permissions#additional-directories-grant-file-access-not-configuration). Outside a project thread, the `enabledPlugins` and `extraKnownMarketplaces` keys can also come from each repository's `.claude/settings.json`. If you start the runner with [`--trust-workspace false`](/docs/en/self-hosted-environments-reference#runner-cli-flags), Claude Code skips both keys. Skipping `enabledPlugins` requires Claude Code v2.1.323 or later.

### Apply a hook or rule across sessions

To run a hook or apply a permission rule whichever directory a session starts in, put it in `~/.claude/settings.json` on the runner host. The runner [seeds the host file into every session](#how-each-session’s-config-is-assembled).

In that file, write `Read` and `Edit` rule paths as `//` absolute or `~/` home-relative [patterns](/docs/en/permissions#read-and-edit). Other patterns anchor at the settings source or the current directory.

### Repository-committed permission rules

Don't put a bare `"Edit"`, `"Write"`, or `"NotebookEdit"` entry in a repository-committed `permissions.allow`. A bare file-tool rule matches the tool regardless of path, granting writes anywhere on the host rather than only the workspace, so the runner's write-scope confine guard flags the session; with [`--confine-repo-settings enforce`](/docs/en/self-hosted-environments-reference#runner-cli-flags) it refuses to spawn the session instead of logging and continuing. See the [hardening section](/docs/en/self-hosted-environments-deploy#harden-your-deployment).

How you write a file-tool rule depends on which settings file holds it:

* **Repository-committed settings**: scope the rule to the workspace, such as `"Edit(/**)"`. A single leading slash is relative to the project root.
* **`settings.json` on the runner host**: you can use a bare file-tool rule.

A `defaultMode` of `auto` is only honored from the image-wide or user-level settings file, so a checked-out repository can't grant itself auto mode. For which modes cloud sessions accept and the full rule syntax, see [permission modes](/docs/en/permission-modes).

## What's next

* [Reference](/docs/en/self-hosted-environments-reference): every CLI flag, environment variable, and metric
* [Verify session identity](/docs/en/self-hosted-environments-identity): validate the session token from services outside the runner