# Deploy self-hosted environments to production
Source: https://code.claude.com/docs/en/self-hosted-environments-deploy

Run self-hosted runners in production: security hardening, network egress control, git credentials, Kubernetes and Compose recipes, and troubleshooting.

> [!NOTE]
>
> Self-hosted environments are in public beta on Team and Enterprise plans; [Availability and limitations](/docs/en/self-hosted-environments#availability-and-limitations) covers the enablement path. This page covers running the fleet in production; see the [quickstart](/docs/en/self-hosted-environments-quickstart) for your first runner and session.

A [self-hosted environment](/docs/en/self-hosted-environments) runs Claude Code [cloud sessions](/docs/en/claude-code-on-the-web) on runners you deploy inside your network, and in production those sessions execute model-directed code on behalf of everyone who can dispatch a session to the environment. This page is for the operator taking a working environment to production. It works through the deployment in order: what to lock down before connecting real systems, the egress the fleet needs, how sessions authenticate to your git host, the deployment recipes themselves, and what to check when sessions misbehave.

## Harden your deployment

A self-hosted runner executes arbitrary, model-directed code on your infrastructure on behalf of everyone who can dispatch a session to its environment. That's any member of your Anthropic organization, and anyone who can start a [Claude Tag](https://claude.com/docs/claude-tag/overview) channel session in a scope an Owner routed to the environment. Work through each item before you connect an environment to production systems:

* **Ephemeral, per-session containers**: run each runner process in a fresh container or VM that's destroyed when the process exits, with `--capacity 1` and the default `--drain-grace-sec 0` so each container serves exactly one session. At a higher capacity, or with a positive drain grace, one container serves multiple sessions from the same [locked owner](/docs/en/self-hosted-environments#key-concepts); see [Runner lifecycle](/docs/en/self-hosted-environments#runner-lifecycle). Don't reuse a filesystem between runner restarts, except in the deliberate [pre-warmed checkout](#reuse-a-pre-warmed-checkout) setup, and never across owners.
  * When the runner stops a session, it sends no signal to a process still running after its shell command exited, such as a service that daemonized. Destroying the container or VM ends that process.
* **No broad credentials in the image**: don't include long-lived SSH keys, cloud-provider credentials, or personal access tokens that grant more than a session needs. Mint credentials used during a session, such as push or API tokens, per session from your [wrapper script](/docs/en/self-hosted-environments-configuration#wrapper-scripts). The initial clone happens before the wrapper runs, so handle it with a [`checkout` lifecycle hook](/docs/en/self-hosted-environments-configuration#checkout), or with [`--use-anthropic-git-proxy`](#use-the-anthropic-git-proxy) when all of a session's repositories are on github.com. For both, see [Configure git](#configure-git).
* **Keep the host's GitHub credentials away from sessions**: Claude can use any GitHub credential a session can read, with whatever access that credential grants. Keep the runner host's own broadly scoped GitHub credentials out of anything a session can read. Such a credential can be a personal access token, the token `gh auth login` saves for your account, or a `GH_TOKEN` in the runner's environment.
  * **With [Anthropic-managed git](#use-the-anthropic-git-proxy)**: with such a credential, Claude reaches GitHub directly instead of through Anthropic-managed git.
  * **Without Anthropic-managed git**: a clone credential can stay in the image if you scope it as tightly as [Ship git config in your image](#ship-git-config-in-your-image) describes.
* **Keep the environment secret off session-running hosts**: the environment secret can register runners and pick up any session queued on the environment. Prefer [on-demand runners](/docs/en/self-hosted-environments-configuration#on-demand-runners) that start on a different host from the orchestrator that launches them, so the secret stays on the orchestrator host. On a fixed fleet, treat the environment-secret file as readable by every session and rotate the secret after any suspected session compromise.
  * **After a suspected compromise, first revoke the suspect session**: before you stop its runner or revoke the secret, select **Revoke token** in the session's menu on the **Activity** tab. No runner can then resume it.
  * **Then replace the secret**: have an [Owner](/docs/en/cloud-environments#organization-shared-environments) create a new secret and revoke the old one from the environment's **Configuration** tab, then roll out the new one. Anthropic refuses every orchestrator and runner on the old secret, on-demand runners from its [work orders](/docs/en/self-hosted-environments-configuration#on-demand-runners) included. Your runners exit, interrupting their sessions.
* **Default-deny network egress**: restrict runner and session container outbound traffic at your own network boundary on every environment; [Default-deny egress](#default-deny-egress) covers what to allow and why.
* **Least-privilege host IAM**: the compute identity attached to the runner host, such as an instance profile or node service account, should grant only what the runner itself needs. Sessions should obtain their own credentials through your wrapper script rather than inheriting the host's.
* **Block the cloud metadata endpoint from sessions**: keeping sessions off the host identity requires blocking their access to the cloud metadata endpoint, and subnet-level egress policies don't intercept link-local metadata traffic, so block it in the container itself:

  * IMDSv2 with a hop limit of one
  * GKE Workload Identity with metadata concealment
  * An explicit deny for `169.254.169.254` in the session container's network namespace

  The block applies to your wrapper script and lifecycle hooks too, since they share the container. Authenticate any token exchange with the [session JWT](/docs/en/self-hosted-environments-identity) against your own token service over allowlisted egress, or use a file-based web identity such as IAM Roles for Service Accounts (IRSA) on Amazon EKS.

  Behind a [self-hosted Agent Proxy](/docs/en/self-hosted-agent-proxy), a session JWT exchange needs a runner that [registers directly](/docs/en/self-hosted-agent-proxy-deploy#register-a-runner-directly-with-anthropic).
* **Per-runner filesystem isolation**: each runner process gets its own working directory that no other process on the host can read or write. Make `--hooks-dir`, the wrapper script, and the host's `~/.claude/` read-only to the session, either built into the image or mounted read-only.
* **Network isolation**: give each runner container its own network namespace, so it doesn't share the loopback address of the host or of other containers.
* **Dispatch has no per-environment access control**: any member of your Anthropic organization can dispatch a session to any of its environments. If an Owner [routes Claude Tag channels to the environment](/docs/en/cloud-environments#set-the-environment-a-claude-tag-channel-uses), anyone the [Claude Tag access setting](https://claude.com/docs/claude-tag/admins/restrict-access#restrict-who-can-use-claude) admits can start channel sessions that run there. By default that's anyone in the connected Slack workspace, with or without a Claude account. Treat every runner host as reachable for code execution by everyone who can dispatch to it, and place on a runner host only data and credentials that all of those people are allowed to read. [`--lock-to-account`](/docs/en/self-hosted-environments-reference#runner-cli-flags) bounds which account's sessions a given host executes, but it doesn't narrow who can dispatch into the environment. To make self-hosted environments the only picker option, an [Owner](/docs/en/cloud-environments#organization-shared-environments) can hide Anthropic-hosted environments for the whole organization from the [**Cloud environments** page](https://claude.ai/admin-settings/cloud-environments).
* **Enforce the repo-settings guard**: choose the guard mode with [`--confine-repo-settings`](/docs/en/self-hosted-environments-reference#runner-cli-flags). The default `warn` logs a violation and still spawns the session, `enforce` refuses the session, and `off` disables the scan. The runner scans each repository's committed settings for:

  * A grant that resolves outside that session's own workspace: an `additionalDirectories` entry, an `Edit`, `Write`, or `NotebookEdit` rule in `permissions.allow`, or a `sandbox.filesystem.allowWrite` or `allowRead` entry
  * A non-empty `env` block
  * An operator-posture override such as `sandbox.enabled: false`

  The guard runs regardless of [`--trust-workspace`](/docs/en/self-hosted-environments-reference#runner-cli-flags). It doesn't cover other repository configuration, such as hooks, `.mcp.json`, or Bash rules. See [Permissions and tool approval](/docs/en/self-hosted-environments-configuration#permissions-and-tool-approval) for where those grants belong.

> [!NOTE]
>
> If your organization has [IP allowlisting](https://support.claude.com/en/articles/13200993-restrict-access-to-claude-with-ip-allowlisting) enabled, add the public egress addresses of your runners and session containers to the allowlist before you start them. If you run [on-demand runners](/docs/en/self-hosted-environments-configuration#on-demand-runners), add the orchestrator host's address too. With a [self-hosted Agent Proxy](/docs/en/self-hosted-agent-proxy), add the proxy's outbound address. Don't rely on the allowlist as a network control for runner or session traffic. Apply default-deny egress at your own network boundary instead.

## Network requirements

The runner and the session children it spawns make outbound connections to the hosts below. Restrict session-container egress to these hosts and the specific internal services that sessions need to reach; [Default-deny egress](#default-deny-egress) covers how and why. Behind a [self-hosted Agent Proxy](/docs/en/self-hosted-agent-proxy), narrow it further to the [runner egress rule](/docs/en/self-hosted-agent-proxy-setup#apply-the-runner-egress-rule).

Without a self-hosted Agent Proxy, these hosts are required:

| Host | Port | Used for |
| :- | :- | :- |
| `api.anthropic.com` | 443, HTTPS; WSS for [Anthropic-managed git](#use-the-anthropic-git-proxy) | Runner control plane and session streaming, model inference, feature flags, product analytics, [JWKS](/docs/en/self-hosted-environments-identity) key fetches, commit signing, and Anthropic-managed git when `--use-anthropic-git-proxy` is set |
| Your git host, such as `github.com` or your GitHub Enterprise host | 443 or 22 | Cloning and pushing repositories on each git host the runner's sessions use. On a runner that uses [`--use-anthropic-git-proxy`](#use-the-anthropic-git-proxy), see [when the `github.com` path is still needed](#github-com-egress-with-the-anthropic-git-proxy). |

A runner that uses [`--use-anthropic-git-proxy`](#use-the-anthropic-git-proxy) routes its `github.com` git traffic through `api.anthropic.com`, so it doesn't need the git host path for `github.com`. It still needs that path if you set `--push-outcome-on-release` or push from a `post-session` hook.

Whether these hosts are needed depends on your configuration:

| Host | Port | When required |
| :- | :- | :- |
| `api.github.com` | 443 | With or without `--use-anthropic-git-proxy`, when the runner image includes the [GitHub CLI](#github-api-access-with-the-github-cli) and you give sessions a github.com credential, such as a `GH_TOKEN` |
| `downloads.claude.ai` | 443 | At install time, when you install or update Claude Code on the host with the native installer; the `install.sh` script itself is served from `claude.ai`. At session runtime, only when sessions install plugins from the official Anthropic marketplace. |
| `storage.googleapis.com` | 443 | At session runtime, for the plugin install counts and metadata shown in `/plugin`. |
| `code.claude.com` and `claude.com` | 443 | Documentation lookups by the built-in claude-code-guide agent and pre-approved WebFetch requests during sessions. Blocking these hosts only affects documentation lookups. |
| `*.frame.claudeusercontent.com` | 443 | Only when the [Artifact tool](/docs/en/artifacts#availability) is available for sessions in your organization; defaults vary by plan, per the availability table there. Set `CLAUDE_CODE_DISABLE_ARTIFACT=1` on the runner to keep the tool disabled regardless of the organization setting. |
| `registry.npmjs.org` | 443 | When a session installs a plugin, both for fetching npm-source plugin packages and for installing a plugin's Node.js dependencies, or when an `npx`-launched MCP server runs |
| An internal mirror of the package registries your builds use, or the registries themselves | 443, or your mirror's port | When sessions install dependencies to build or test your repositories |
| `http-intake.logs.us5.datadoghq.com` | 443 | Anthropic operational metrics. Only when `CLAUDE_CODE_BYOC_ENABLE_DATADOG=1` is set; off by default in self-hosted environments. |
| `browser-intake-us5-datadoghq.com` | 443 | Anthropic error-report uploads, sent only when [error reporting](/docs/en/data-usage#telemetry-services) is enabled for the session's account. Suppressed by `DISABLE_ERROR_REPORTING=1` or `DISABLE_TELEMETRY=1`. |
| Your cloud provider's endpoints for model requests, model lookups, and renewing credentials, such as `bedrock-runtime.us-east-1.amazonaws.com` or `aiplatform.googleapis.com` | 443 | Only when the runner [sends model requests to Amazon Bedrock or Google Cloud's Agent Platform](/docs/en/self-hosted-environments-configuration#send-model-requests-to-bedrock-or-agent-platform) |

You don't need to allowlist these hosts for runner or session traffic:

* **`statsig.anthropic.com`, `*.sentry.io`, `claude.ai`, and `platform.claude.com`**: these hosts appear in some older enterprise network checklists, but the runner doesn't reach them. Feature-flag fetches go to `api.anthropic.com`, and the runner authenticates with the environment secret rather than interactive OAuth.
* **`mcp-proxy.anthropic.com`**: self-hosted sessions don't use it. When connector delivery is enabled for your organization, your organization's claude.ai connectors reach sessions through `api.anthropic.com`. See [MCP servers](/docs/en/self-hosted-environments-configuration#mcp-servers).

These host-side flows do reach `claude.ai`, so run them from a host whose egress allows it rather than widening session-container egress:

* **The one-line installer**: fetches `install.sh` from `claude.ai` at install time.
* **Interactive `claude auth login`**: signs in through `claude.ai`, `claude.com`, and `platform.claude.com`. The [guided setup](/docs/en/self-hosted-environments-quickstart#run-the-guided-setup), `doctor`'s signed-in mode, and [CI dispatch](/docs/en/self-hosted-environments-testing#authenticate-from-ci) use it. For a claude.ai account, the browser you sign in with also loads scripts from `assets-proxy.anthropic.com` and browser checks from `hcaptcha.com`, `*.hcaptcha.com`, `captcha.claudeusercontent.com`, and `challenges.cloudflare.com`.

To complete `claude auth login` with single sign-on (SSO), also allow egress to `api.workos.com` and `sso.claude.com` from the machine where your browser runs. If the redirect URI or Assertion Consumer Service (ACS) URL in your identity provider's SSO settings for Claude is on `auth.workos.com`, allow that domain too.

### Default-deny egress

Deploy runner and session containers in a network segment or namespace whose outbound traffic is limited to the hosts in the [network requirements table](#network-requirements), your git host, and the specific internal services sessions need to reach. The product can't verify or enforce this, so apply it at your own network boundary on every environment. Session code is model-directed and can attempt connections to arbitrary hosts; default-deny egress at the network layer bounds where those attempts can land. This applies regardless of permission mode: the default pre-approved tool set already includes `Bash`, so shell egress runs without a prompt even without [auto mode](/docs/en/self-hosted-environments-configuration#permissions-and-tool-approval).

> [!NOTE]
>
> Behind a [self-hosted Agent Proxy](/docs/en/self-hosted-agent-proxy), replace that list of allowed hosts with the [runner egress rule](/docs/en/self-hosted-agent-proxy-setup#apply-the-runner-egress-rule).

For details on which telemetry each session emits and how to turn it off, see [Telemetry](/docs/en/self-hosted-environments-reference#telemetry).

### Authenticate to an egress proxy

Some corporate egress proxies require a `Proxy-Authorization` header on every connection. The token in that header often rotates too fast to write into the proxy URL you set in `HTTPS_PROXY`. Set `HTTPS_PROXY` or `HTTP_PROXY` to your proxy's URL as usual, then set `--proxy-authorization-command` or `--proxy-authorization-file` to tell the runner where to read the header value from. Both flags require Claude Code v2.1.238 or later.

#### Choose where the `Proxy-Authorization` value comes from

Pick the flag that matches how you produce the `Proxy-Authorization` token:

* **[`--proxy-authorization-command <command>`](/docs/en/self-hosted-environments-reference#runner-cli-flags)**: choose this for a token you generate on demand. The runner runs the shell command and uses its trimmed stdout as the header value, for example `Bearer <token>`.
* **[`--proxy-authorization-file <path>`](/docs/en/self-hosted-environments-reference#runner-cli-flags)**: choose this for a token another process rotates in place. The runner reads the file and uses its trimmed contents as the header value.

#### Configurations the runner refuses to start with

Each flag also has an environment variable form, listed beside it in the [runner CLI flags reference](/docs/en/self-hosted-environments-reference#runner-cli-flags). Before the runner contacts your proxy or the control plane, it checks the flags and their variables, and refuses to start in these cases:

* **Both flags set**: one flag plus the other flag's environment variable counts as setting both.
* **Either flag with `--nested-model-access`**: remove the proxy-authorization flag or turn off `--nested-model-access`.
* **No proxy URL**: neither `HTTPS_PROXY` nor `HTTP_PROXY` holds an `http://` or `https://` URL. The runner reads both variables in upper or lower case, and doesn't consult `ALL_PROXY`.
* **Either flag passed to the orchestrator subcommand**: `self-hosted-runner orchestrator` doesn't accept the flags or their environment variables. Pass the flag to each runner the orchestrator starts instead.
* **Either flag with a self-hosted Agent Proxy URL**: `--agent-proxy-url` or its environment variable is set too. Behind an Agent Proxy, remove the proxy-authorization flag and give the runner a direct path to the Agent Proxy, as [Runner requirements behind the Agent Proxy](/docs/en/self-hosted-agent-proxy-setup#runner-requirements-behind-the-agent-proxy) describes.

#### What the runner changes while a proxy-authorization flag is set

With either flag set, the runner starts a listener of its own and sends proxy traffic from itself, its lifecycle hooks, and its sessions through that listener. The listener adds the `Proxy-Authorization` header on the way to your proxy.

* **Listener**: the listener is a forward proxy on `127.0.0.1`. The runner starts the listener before registering with the control plane, and exits at startup if the listener can't start.
* **Proxy variables**: the runner rewrites whichever of `HTTPS_PROXY` and `HTTP_PROXY` you set so that it points at the listener. That rewritten value reaches the runner itself, its lifecycle hooks, and every session it runs.
* **Token rotation**: when you rotate the token, new connections carry the new one without a runner restart. For each connection the listener opens to your proxy, the runner runs your command or reads your file again and adds the result as the header. A connection that's already open stays usable with the old token until your proxy closes it or the runner exits.
* **Session environment**: a session reaches your proxy only through the listener. In each session's environment the runner removes `ALL_PROXY`, removes any spelling of `HTTPS_PROXY` or `HTTP_PROXY` that you didn't set, and pins `NO_PROXY` to the runner's own value.
* **Logs**: the runner never logs the header value.

## Configure git

The runner manages repository checkouts but doesn't configure git identity or credentials by default. You control the runner's image and process environment, so you control the git config. Choose one of two approaches:

* **Let the runner configure git**: start the runner with `--configure-git` to have it write the same identity and commit-signing config that Anthropic-hosted sessions use
* **Ship git config in your image**: set identity and push credentials yourself, for example to commit under your own bot identity

For repositories on github.com, you can also start the runner with [`--use-anthropic-git-proxy`](#use-the-anthropic-git-proxy), or set `CLAUDE_RUNNER_USE_GIT_PROXY=1`, to ask Anthropic to serve git for the runner's sessions.

Git version floors on the runner host: [`--configure-git`](#let-the-runner-configure-git) SSH commit signing requires Git 2.34 or later, [`--use-anthropic-git-proxy`](#use-the-anthropic-git-proxy) requires 2.32 or later, and resuming sessions from branches pushed by [`--push-outcome-on-release`](/docs/en/self-hosted-environments-reference#runner-cli-flags) requires 2.29 or later. Git 2.24 is sufficient if you omit all three and manage git identity yourself.

> [!NOTE]
>
> Behind a self-hosted Agent Proxy, see the git version in [Runner requirements behind the Agent Proxy](/docs/en/self-hosted-agent-proxy-setup#runner-requirements-behind-the-agent-proxy). Unless the runner uses Anthropic-managed git or a [`checkout` hook](/docs/en/self-hosted-environments-configuration#checkout), its HTTPS clone goes through the Agent Proxy without the machine's own git sign-in. Save that credential in a [Claude Tag bundle](/docs/en/self-hosted-agent-proxy-setup#hosts-that-sessions-reach-through-the-agent-proxy) instead. For the runner's pushes and its lifecycle hooks' clones and pushes, see [Runner traffic that skips the Agent Proxy](/docs/en/self-hosted-agent-proxy-deploy#runner-traffic-that-skips-the-agent-proxy).

### Let the runner configure git

Start the runner with `--configure-git`, or set `SELF_HOSTED_RUNNER_CONFIGURE_GIT=1`, to have it write global git config at startup:

* `user.name = Claude` and `user.email = noreply@anthropic.com`, matching Anthropic-hosted sessions
* SSH-format commit and tag signing, routed through a runner-managed shim that signs each commit via Anthropic's signing service using the session's own credentials. Signatures are verifiable on GitHub against Anthropic's published SSH signing key.
* `push.negotiate = true`, so git asks your git host which commits it already has before packing a push. Requires Claude Code v2.1.257 or later.
* `core.hooksPath` pointing at a runner-managed hooks directory. Its `commit-msg` and `prepare-commit-msg` hooks add a `Co-authored-by:` trailer for the session's creator to each commit. The trailer is built from the email in [`CCR_SESSION_ACCOUNT_EMAIL`](/docs/en/self-hosted-environments-configuration#wrapper-scripts) and omitted when that variable is unset. If your image already sets `core.hooksPath` and the runner doesn't use [Anthropic-managed git](#use-the-anthropic-git-proxy), the runner keeps your setting, skips installing these hooks, and prints a `[runner:git]` warning.

Commit signing requires git 2.34 or later; the runner checks at startup and exits with an error if your git is older. This flag doesn't configure push credentials, which you still provide in the image.

On a runner on v2.1.280 or later, commits you make from a `checkout` or `post-session` lifecycle hook are signed as the session too, without the `Co-authored-by:` trailer. [Git configuration inside lifecycle hooks](/docs/en/self-hosted-environments-configuration#git-configuration-inside-lifecycle-hooks) describes the git settings the runner fixes inside those hooks.

> [!NOTE]
>
> With or without `--configure-git`, Claude Code instructs Claude to end its commit messages with a `Claude-Session: <url>` trailer. To turn off that trailer instruction, set [`attribution.sessionUrl`](/docs/en/settings-reference#attribution-sessionurl) to `false` in the runner host's [`~/.claude/settings.json`](/docs/en/self-hosted-environments-configuration#how-each-session’s-config-is-assembled), then restart the runner.

### Ship git config in your image

Git identity is required for any commit. Set it system-wide in your Dockerfile so the config applies regardless of which user the runner process runs as:

```dockerfile theme={null}
RUN git config --system user.name "Claude" && \
    git config --system user.email "noreply@anthropic.com"
```

Without an identity, `git commit` fails with `Please tell me who you are` and sessions can't make progress. You can use your own bot identity instead; the runner doesn't override these values.

Don't bake long-lived or broadly scoped push credentials into a shared runner image: a credential in the image is available to every session the image runs, whoever started it. Instead, have your [wrapper script](/docs/en/self-hosted-environments-configuration#wrapper-scripts) exchange the session JWT with your own token service for a short-lived, least-scoped token [based on the session's creator](/docs/en/self-hosted-environments-configuration#provision-credentials-scoped-to-the-session-creator). Pair it with an [ephemeral per-session container](#harden-your-deployment), which requires `--capacity 1`.

> [!NOTE]
>
> Behind a self-hosted Agent Proxy, a session JWT exchange needs a runner that [registers directly](/docs/en/self-hosted-agent-proxy-deploy#register-a-runner-directly-with-anthropic).

If you must configure push credentials at the image level, for example for a read-only deploy key, scope them as tightly as your git host allows:

* An SSH deploy key limited to one repository with a `url.<base>.insteadOf` rewrite
* A `credential.helper` that returns a minimally scoped token
* `GIT_SSH_COMMAND` pointing at a narrowly scoped key

Whichever mechanism you configure must work without a prompt, because the runner's built-in clone and fetch disable the prompts that git, SSH, and Git Credential Manager would otherwise show:

* The runner sets `GIT_TERMINAL_PROMPT=0`, so git doesn't ask for a username or password.
* The runner runs SSH with `BatchMode=yes`, appended to your `GIT_SSH_COMMAND` if you set one, so SSH doesn't ask for a passphrase or host confirmation.
* The runner sets `GCM_INTERACTIVE=never`, so Git Credential Manager doesn't open a sign-in dialog. Before v2.1.229, repository preparation could hang on a Git Credential Manager prompt.
* The runner clears `core.askPass`, so if you use an askpass helper, set it through the `GIT_ASKPASS` environment variable instead.

If your git host rejects the credential, or you didn't configure one, the runner retries a few times and then fails repository preparation when the repository is the one the session pushes results to. For a repository the session only reads from, [Troubleshooting](#troubleshooting) covers when the runner skips it instead. The runner doesn't pass these settings into the session's environment.

Keep any program you name in `GIT_SSH_COMMAND` or `GIT_ASKPASS` where sessions can't write to it, the way the [hardening checklist](#harden-your-deployment) asks for the hooks directory and the wrapper script. The same goes for any key or file on that program's command line. The runner's own git runs that program when it clones or fetches.

If checkout directories are owned by a different uid than the runner process, git refuses to operate on them; add `safe.directory`:

```dockerfile theme={null}
RUN git config --system --add safe.directory '*'
```

### Use the Anthropic git proxy

With the Anthropic git proxy, also called Anthropic-managed git, the runner image needs no SSH keys, credential helper, `.netrc`, or other git credentials for the session itself. Instead, the runner asks Anthropic to serve git for its sessions. For a user's session that Anthropic serves, the runner's clone and the session's own fetches and pushes go through Anthropic, which uses the GitHub OAuth token stored for the session's creator. [How Anthropic serves git for a session](#how-anthropic-serves-git-for-a-session) covers bot and agent sessions.

A runner that reaches your git host with its own credentials doesn't need the git proxy, and its git works with any git host.

In exchange, the git proxy limits what the runner supports and changes what it needs:

* **github.com only**: Anthropic serves a session only when all of its repositories are on github.com, and the git proxy doesn't support GitHub Enterprise Server yet. On a runner with the git proxy, a session with a repository on another git host [fails to start](#when-anthropic-doesnt-serve-a-session).
* **Credentials for the session's repositories only**: Anthropic supplies git credentials for the repositories that are part of the session, not for other repositories on the same git host. A private submodule, a dependency that your package manager fetches with git, or a plugin marketplace in another repository gets no credential from Anthropic. Ask the people who create sessions to [add every repository](/docs/en/web-quickstart#start-a-task) a session needs when they create it.

  Each run of a [cloud scheduled task](/docs/en/routines) is a session with the task's repositories, so ask each task's owner to [add every repository its runs need](/docs/en/routines#edit-and-control-routines).
* **Branch pushes only**: a push that deletes a branch fails, and so does a push to any other kind of ref, such as a tag. For which branches a push can update, see [GitHub proxy](/docs/en/cloud-environments#github-proxy).
* **Connected GitHub accounts**: ask each person who creates user sessions with a repository to [connect GitHub](/docs/en/web-quickstart#connect-github). Without their own connection, those sessions [don't start](#creator-has-no-github-connection).
* **`--capacity 1`**: the git proxy requires one session per runner process, so run more replicas for parallelism. [Turn the Anthropic git proxy on](#turn-the-anthropic-git-proxy-on) lists the requirements.
* **Replaced global git config**: the runner [deletes and replaces the global git config](#git-proxy-replaces-global-git-config) of the user it runs as. Run it as a dedicated user or in a container.
* **Host credentials for host pushes**: the runner's [`--push-outcome-on-release`](/docs/en/self-hosted-environments-reference#runner-cli-flags) push and any push your [`post-session` hook](/docs/en/self-hosted-environments-configuration#post-session) makes still use the runner host's own git credentials and its [network path to `github.com`](#github-com-egress-with-the-anthropic-git-proxy). Keep those credentials out of the [global git config](#git-proxy-replaces-global-git-config), and see [Ship git config in your image](#ship-git-config-in-your-image) for ways to supply them.
* **Per-session decision**: Anthropic decides for each session on the runner whether to serve its git, and a session it doesn't serve fails to start. [When sessions fail to start on a runner with the git proxy](#when-anthropic-doesnt-serve-a-session) covers the causes.

> [!WARNING]
>
> With `--use-anthropic-git-proxy` set, the runner deletes and replaces the global git config of the user it runs as, and keeps no backup. It does this at startup and before each session. A login or credential helper you kept there is lost. Settings that [`--configure-git`](#let-the-runner-configure-git) writes survive. Run the runner as a dedicated user or in a container, never as your own user.
>
> The global git config is all three of `~/.gitconfig`, the file that `GIT_CONFIG_GLOBAL` names if you set it, and the whole `$XDG_CONFIG_HOME/git` directory, by default `~/.config/git`.

Keep git settings that aren't secret, such as identity and `safe.directory`, in the system git configuration.

#### Turn the Anthropic git proxy on

Before you start the runner with `--use-anthropic-git-proxy`, confirm that the runner host meets each of these requirements. The runner refuses to start when the capacity or git requirement is unmet:

* **Claude Code v2.1.267 or later**
* **`--capacity 1`, the default**: each runner process handles one session at a time, so run more replicas for parallelism.
* **Git 2.32 or later**: older git ignores the per-session git configuration that the runner sets up for the git proxy.

> [!WARNING]
>
> The [Kubernetes](#kubernetes) and [Docker Compose](#docker-compose) recipes on this page use `--capacity 4`. If you add `--use-anthropic-git-proxy` or `CLAUDE_RUNNER_USE_GIT_PROXY=1` to one of them without changing the capacity to `1`, the runner exits at startup every time your orchestrator restarts it. Set `--capacity 1` and run more replicas for parallelism. [When the runner exits](#when-the-runner-exits) shows the line the runner prints.

To turn the git proxy on, add `--use-anthropic-git-proxy` to the runner's command, or set `CLAUDE_RUNNER_USE_GIT_PROXY=1` in the runner's environment.

This command, run in a shell on the runner host, starts the [quickstart](/docs/en/self-hosted-environments-quickstart#set-up-manually)'s runner, locked to your account, with the git proxy on:

```bash theme={null}
claude self-hosted-runner --environment-secret-file '/etc/claude/environment-secret' --base-dir '<writable-dir>' --lock-to-account '<your-email>' --use-anthropic-git-proxy
```

At startup, the runner prints `Registering as opted in to Anthropic-managed git (--use-anthropic-git-proxy)`. Anthropic then decides for each session on that runner whether to serve its git. For each session it serves, the runner logs a `[runner:session]` line containing `governed git ACTIVE`. If a session fails to start instead, see [When sessions fail to start on a runner with the git proxy](#when-anthropic-doesnt-serve-a-session).

#### How Anthropic serves git for a session

For a session that Anthropic serves, the runner's clone and the session's own fetches and pushes go through Anthropic, authenticated with the session's own short-lived token:

* **User sessions**: Anthropic uses the GitHub OAuth token stored for the session's creator.
* **Bot and agent sessions**: Anthropic uses your organization's GitHub App installation token.
* **URL rewrites**: `--git-host-rewrite` and `--git-ssh-rewrite` have no effect on a repository that the git proxy serves.

#### When sessions fail to start on a runner with the git proxy

On a runner started with `--use-anthropic-git-proxy`, a session fails to start when Anthropic doesn't serve its git. Look in the runner's log for a git error that names an `api.anthropic.com` address containing `/git_proxy/`.

For each session, a runner on Claude Code v2.1.267 or later also logs either a `[runner:session]` line containing `governed git ACTIVE` when Anthropic serves the session's git, or one `[runner:warn]` line containing `the server withheld Anthropic-managed git for this session` when it doesn't. Find the line you're seeing among these cases:

* **Neither `governed git ACTIVE` nor the `withheld` line**: if the runner is older than Claude Code v2.1.267, update the runner by following [Pin the version](#pin-the-version).
* **The `withheld` line**: Anthropic didn't serve the session. A runner that worked with the git proxy before can fail this way with no change on your side.
  * **A repository isn't on github.com**: a session with even one repository on another git host, such as GitHub Enterprise Server, isn't served, including its github.com repositories. [Turn the Anthropic git proxy off](#turn-the-anthropic-git-proxy-off) for that environment's runners.
  * **Every repository is on github.com**: report the failure to [your Anthropic account team](#report-an-issue) with the session ID from the `withheld` line. Anthropic records the reason on its side.
* **A line containing `remote: access denied by the git proxy`**: a session that Anthropic serves can still be refused, for example when organization policy denies git access for the session, or the session isn't authorized for the repository. The runner's log then shows a line containing `remote: access denied by the git proxy`, and the rest of that line says why.
* **`GitHub authentication required`**: this appears when the session's creator has no working GitHub connection on claude.ai. The session's clone fails, and the git error contains `GitHub authentication required. Please reconnect your GitHub account.` Ask that person to connect or reconnect GitHub in their claude.ai settings.

After you fix the cause, restart the runners that failed the sessions, then have each creator send a message in their session or an Owner select **Retry**.

#### Turn the Anthropic git proxy off

If sessions in an environment use a repository on a git host other than github.com, such as GitHub Enterprise Server, turn `--use-anthropic-git-proxy` off for that environment's runners.

**1. Remove the flag**

Remove `--use-anthropic-git-proxy` from the runner's command. If you set `CLAUDE_RUNNER_USE_GIT_PROXY` in the runner's environment, such as a pod spec or a Compose file, remove it there. In a shell, unset it:

```bash theme={null}
unset CLAUDE_RUNNER_USE_GIT_PROXY
```

**2. Give the runner git credentials**

Provide credentials that work without a prompt for every git host the runners' sessions use, github.com included. Any credential that was in the runner user's global git config is gone, because the runner deleted that config while `--use-anthropic-git-proxy` was set. [Ship credentials in your image](#ship-git-config-in-your-image) or use a [`checkout` lifecycle hook](/docs/en/self-hosted-environments-configuration#checkout).

To keep credentials in the [global git config](#git-proxy-replaces-global-git-config) instead, [stop the runners](#shutdown-timing) first, because a runner started with the flag rewrites it before each session. Then delete `$XDG_CONFIG_HOME/git`, by default `~/.config/git`, and replace `~/.gitconfig`, or the file that `GIT_CONFIG_GLOBAL` names, with your own.

**3. Open the network path**

Allow the runner to reach each git host the runners' sessions use on port 443 or 22. See the git host row in [Network requirements](#network-requirements).

**4. Restart the runners**

Restart the runners so that they register without the git proxy. Then start each failed session again.

#### GitHub API access without the GitHub CLI

If your runner image doesn't include the GitHub CLI, Claude Code can provide a built-in `gh`, so Claude can still open pull requests, comment, and read CI results. The built-in `gh` is for runners that use Anthropic-managed git. It supports one command, `gh api`, which calls GitHub's REST API. Requires Claude Code v2.1.287 or later in the runner image.

This command opens a pull request in place of `gh pr create`. The built-in `gh` fills in `{owner}` and `{repo}` for the current repository:

```bash theme={null}
gh api repos/{owner}/{repo}/pulls -f title='Fix' -f head='my-branch' -f base='main'
```

* **Credentials**: the built-in `gh` sends its REST requests through Anthropic-managed git, which supplies the GitHub credential on Anthropic's side, so the image needs no GitHub token for it
* **Which sessions get it**: Anthropic decides per session whether Anthropic-managed git serves the session's `gh`. When it does, the `[runner:session] governed git ACTIVE` line that the runner logs for the session shows `gh_path_shim=true`. When it doesn't, the session has no `gh`
* **`jq`**: install `jq` in the image if you want `--jq` to work
* **[`CLAUDE_CODE_DISABLE_NONESSENTIAL_TRAFFIC`](/docs/en/env-vars)**: if the session environment sets it, Claude Code doesn't provide the built-in `gh`, and the session has no `gh`

#### GitHub API access with the GitHub CLI

If your runner image includes the GitHub CLI for sessions to use, have your [wrapper script](/docs/en/self-hosted-environments-configuration#provision-credentials-scoped-to-the-session-creator) mint a short-lived, least-scoped `GH_TOKEN` per session for the session's creator. When `gh` is on the `PATH` that Claude Code starts with, the session has that `gh` and no [built-in `gh`](#github-api-access-without-the-github-cli). With the token, that `gh` reaches GitHub with whatever access the token grants and outside Anthropic-managed git, so allow [`api.github.com`](#network-requirements).

With Anthropic-managed git, leave the GitHub CLI out of the image to use the built-in `gh` instead.

> [!NOTE]
>
> Behind a self-hosted Agent Proxy, a `GH_TOKEN` in the session doesn't give `gh` access to github.com. See [GitHub tokens and saved credentials behind the Agent Proxy](/docs/en/self-hosted-agent-proxy-deploy#github-tokens-and-saved-credentials-behind-the-agent-proxy).

#### Trust a private certificate authority with Anthropic-managed git

This section applies if you set `GIT_SSL_CAINFO` or `GIT_SSL_NO_VERIFY` in the environment of a runner whose sessions use Anthropic-managed git. The handling it describes requires the runner to run Claude Code v2.1.283 or later.

When git on the runner must trust a private certificate authority (CA), such as the one a TLS-inspecting proxy signs with, the usual approaches work out as follows:

* **System certificate store**: install your CA in the runner host's system certificate store, and git trusts it without either variable.
* **`GIT_SSL_CAINFO`**: set it to a PEM file of your CAs, for example `GIT_SSL_CAINFO=/etc/ssl/corp-ca.pem`.
* **`GIT_SSL_NO_VERIFY`**: doesn't help behind a re-signing proxy. The runner's own clone through Anthropic-managed git checks certificates even when the variable is set, so that clone fails until git trusts your CA through one of the other two approaches.

For git connections that carry a session's token to Anthropic-managed git, the runner applies the two variables as follows. A [`command` hook](/docs/en/self-hosted-environments-configuration#command) starts with the session's environment, so it gets what git inside the session gets:

* **`GIT_SSL_CAINFO`**: what git checks Anthropic-managed git against depends on where git runs:
  * **Runner's own clone and fetches**: run without the variable and check Anthropic-managed git against a per-session certificate file the runner writes. The runner builds that file from the runner host's system CA bundle and the certificates in your file.
  * **Git inside the session**: gets `http.sslCAInfo` configuration naming your file in place of the variable, plus `http.<url>.sslCAInfo` entries that check Anthropic-managed git against the per-session file.
  * **`checkout` and `post-session` hooks**: inherit the variable unchanged.
* **`GIT_SSL_NO_VERIFY`**: which certificate checks stay off depends on where git runs:
  * **Runner's own clone and fetches**: run without the variable and check the certificate they're presented.
  * **Git inside the session**: gets `http.sslVerify=false` configuration in place of the variable, so checks stay off for other hosts. It also gets `http.<url>.sslVerify=true` entries that keep checks on for Anthropic-managed git.
  * **`checkout` and `post-session` hooks**: when the session has a repository on Anthropic-managed git, get `http.sslVerify=false` configuration in place of the variable. They also get `http.<url>.sslVerify=true` entries that keep checks on for Anthropic-managed git.

The per-session certificate file needs a system CA bundle at `/etc/ssl/certs/ca-certificates.crt` or `/etc/pki/tls/certs/ca-bundle.crt` on the runner host. It also needs a `GIT_SSL_CAINFO` file that the runner's user can read, that holds PEM `CERTIFICATE` blocks, and that is at most 1 MiB. When the runner can't build the per-session file, it logs a `[runner:warn]` line containing `did not build the certificate file` and the reason. Git then uses your file as it is for Anthropic-managed git. Fix what the line names.

For each session that uses Anthropic-managed git, the runner also logs a `[runner:warn]` line that begins `governed git: GIT_SSL_CAINFO is set` or `governed git: GIT_SSL_NO_VERIFY is set`. The line says what the runner did with that variable for its own git, for git inside the session, and for your lifecycle hooks. It ends with whether you need to change anything.

> [!NOTE]
>
> Behind a self-hosted Agent Proxy, the runner also needs to trust the proxy's CAs. See [Trust the CAs of a self-hosted Agent Proxy](/docs/en/self-hosted-agent-proxy-setup#trust-the-cas-of-a-self-hosted-agent-proxy).

### Add github.com repositories to Claude Tag channel sessions

If Claude can't add a github.com repository to a Claude Tag channel session, make sure the channel has access to it, even when your runner can clone it. That access comes from settings on GitHub and in your Claude organization, not from your runner's git credentials.

To give the channel access to the repository, follow these steps:

1. Install the [Claude GitHub App](https://github.com/apps/claude) on the GitHub organization or account that owns the repository, and include that repository in the installation.
2. Have an Owner of your Claude organization who also owns the GitHub organization [link it to your Claude organization](https://claude.com/docs/claude-tag/admins/configure-github#link-your-github-organization).
3. Have an Owner of your Claude organization or someone with the Claude Tag Admin permission [grant the repository](https://claude.com/docs/claude-tag/admins/configure-github#grant-repository-access) to the channel.

Then start a new thread in the channel and [name the repository](https://claude.com/docs/claude-tag/admins/configure-github#how-granted-repositories-reach-a-session) in your first message.

If Claude still can't add the repository, see [If Claude can't reach a repository](https://claude.com/docs/claude-tag/admins/configure-github#if-claude-can%E2%80%99t-reach-a-repository) for where to check the GitHub link and the repository grant.

### Rewrite git URLs for private networks

Repository URLs arrive from the control plane as HTTPS, with the hostname of your git host; for GitHub Enterprise, that's the hostname you configured for the [GitHub Enterprise integration](/docs/en/github-enterprise-server) on claude.ai. Two repeatable flags rewrite those URLs before clone:

* `--git-host-rewrite <from>=<to>`: for split-horizon DNS, where Anthropic reaches your git host via an external hostname but runners must use an internal one
* `--git-ssh-rewrite <host>`: for git hosts that only accept SSH, or a runner host that has only an SSH key. For example, to clone github.com repositories over SSH, add `--git-ssh-rewrite github.com` to the runner command. The runner then rewrites `https://github.com/owner/repo` to `git@github.com:owner/repo`. SSH must [connect without a prompt](#git-must-work-without-a-prompt).

Host rewriting runs first, so list the internal hostname in `--git-ssh-rewrite` if you need both. For full control over checkout, use a [`checkout` lifecycle hook](/docs/en/self-hosted-environments-configuration#checkout).

To clone Bitbucket Cloud repositories over SSH, update the runner to v2.1.335 or later, then point it at `ssh.bitbucket.org`:

1. Add `--git-ssh-rewrite ssh.bitbucket.org` to the runner command. If you already pass `--git-ssh-rewrite bitbucket.org`, remove that flag.
2. Allow egress to `ssh.bitbucket.org` on port 22, and add its host key to the runner's `known_hosts` file.
3. If the runner's SSH config has a `Host bitbucket.org` block, copy its settings other than `HostName bitbucket.org` to a `Host ssh.bitbucket.org` block.

If you already pass `ssh.bitbucket.org` or `altssh.bitbucket.org` to a runner's `--git-ssh-rewrite` flag without `bitbucket.org`, update the runner and keep the flag as it is.

### Start a session on a repository outside GitHub

To run a session on a repository from a git host other than GitHub, start the session from your terminal, in a checkout of that repository. First check the runner's git credentials, network and git proxy, the repository's address, and your branch:

* **Git credentials and network**: [supply credentials](#ship-git-config-in-your-image) that [work without a prompt](#git-must-work-without-a-prompt) for `https://<host>/<owner>/<name>`, the address the runner clones, and let the runner reach your git host, as [Network requirements](#network-requirements) lists. For a git host that only accepts SSH, see [`--git-ssh-rewrite`](#rewrite-git-urls-for-private-networks).
* **Git proxy**: if the environment's runners use the Anthropic git proxy, [turn it off](#turn-the-anthropic-git-proxy-off).
* **Repository address**: check the checkout's `origin` remote. Its host must be a domain name such as `git.example.com` or an SSH alias for one, and its path must have the form `<owner>/<name>`. A nested path such as `group/subgroup/name` doesn't pass. An SSH alias requires Claude Code v2.1.329 or later.
* **Branch**: push the branch you're on to your git host, because the runner clones that branch.

In the checkout, signed in to claude.ai as [Authenticate from CI](/docs/en/self-hosted-environments-testing#authenticate-from-ci) describes, run `claude -p` with [`--environment`](/docs/en/self-hosted-environments-testing#run-the-test-loop) and your environment's `ccpool_...` ID:

```bash theme={null}
claude -p "Fix the login bug" --environment ccpool_abc123 --output-format json
```

When the session is created, the command prints one line of JSON that starts with `{"ok":true`. If the `origin` remote doesn't fit, the command fails with `requires a git source, but no GitHub remote was detected`.

Review and merge on your git host the branches that sessions [push](/docs/en/self-hosted-environments-configuration#prompt-sessions-to-push-their-work).

## Build the runner image

Anthropic doesn't publish a pre-built runner image. Build your own around the `claude` binary, layering in whatever toolchain your repositories need: language runtimes, compilers, package managers, and [MCP](/docs/en/mcp) sidecars.

The recipes below use `--capacity 4`, so one container serves up to four concurrent sessions from the same locked owner. That doesn't provide the per-session container isolation in the [hardening section](#harden-your-deployment): before connecting an environment to production systems, either run the recipes at `--capacity 1` with one container per session, or use [on-demand runners](/docs/en/self-hosted-environments-configuration#on-demand-runners), which also keep the environment secret off session-running hosts. If you add the [Anthropic git proxy](#use-the-anthropic-git-proxy) to one of these recipes, also change `--capacity` to `1`.

This Dockerfile is a minimal starting point. It installs `python3` because the [hooks Anthropic's control plane supplies](/docs/en/self-hosted-environments-configuration#how-each-session’s-config-is-assembled) to Claude Tag sessions, including the one that has Claude post its reply in Slack, run `python3`. Keep `python3` on `PATH` in any image that serves Claude Tag sessions:

```dockerfile theme={null}
FROM debian:bookworm-slim
ARG CLAUDE_CODE_VERSION
RUN apt-get update && apt-get install -y --no-install-recommends git curl ca-certificates openssh-client jq python3 \
 && rm -rf /var/lib/apt/lists/*
RUN curl -fsSL "https://downloads.claude.ai/claude-code-releases/${CLAUDE_CODE_VERSION:?set with --build-arg CLAUDE_CODE_VERSION}/linux-x64/claude" \
      -o /usr/local/bin/claude && chmod +x /usr/local/bin/claude
RUN git config --system user.name "Claude" \
 && git config --system user.email "noreply@anthropic.com" \
 && git config --system --add safe.directory '*'
ENTRYPOINT ["claude"]
```

Swap `linux-x64` for `linux-arm64` if your nodes are ARM, or for `linux-x64-musl` or `linux-arm64-musl` on a musl-based image such as Alpine; see [Alpine Linux setup](/docs/en/setup#alpine-linux-and-musl-based-distributions) for the extra packages musl images need. The URL is the standard Claude Code release location, so you can verify the downloaded binary against the release's signed manifest as described in [Binary integrity and code signing](/docs/en/setup#binary-integrity-and-code-signing). The runner requires Claude Code version 2.1.224 or later, or 2.1.229 or later to serve Claude Tag sessions. Build the image, then push it to your registry and reference it in the recipes below:

```bash theme={null}
# If your model needs a newer release, change stable to latest in the URL
docker build \
  --build-arg CLAUDE_CODE_VERSION="$(curl -fsSL https://downloads.claude.ai/claude-code-releases/stable)" \
  -t <your-registry>/claude-runner:latest .
```

The command substitution looks up the current `stable` release number and passes it as the build argument, so running the same command after a new stable release rebuilds the download layer with the newer binary. To pin a specific release for reproducible builds, pass the version number directly as `CLAUDE_CODE_VERSION`. Replace `stable` with `latest` in the lookup URL when you need a release newer than the stable channel, such as one a [newly launched model requires](/docs/en/model-config).

With a [self-hosted Agent Proxy](/docs/en/self-hosted-agent-proxy), build with Claude Code v2.1.352 or later. For the [egress check script](/docs/en/self-hosted-agent-proxy-setup#save-the-egress-check-script), also add the `iputils-ping` package.

## Size CPU and memory for sessions

Size a runner's container or host for the sessions it runs rather than for the runner process. The runner itself polls for work, prepares each session's checkout, runs your [lifecycle hooks](/docs/en/self-hosted-environments-configuration#lifecycle-hooks), and starts and supervises the session processes. The load comes from the sessions: each one is a Claude Code process plus whatever it starts, such as builds, test suites, package installs, and [MCP servers](/docs/en/mcp).

For one session, start with the following values, stated as Kubernetes requests and limits or your platform's equivalent, and treat them as a starting point rather than a requirement:

* **Memory**: a request and a limit of 4 GiB each, which meets the 4 GB minimum in Claude Code's [system requirements](/docs/en/setup#system-requirements). Keep the two equal so the scheduler accounts for the container's full memory. When the container reaches its memory limit, the kernel kills processes inside it, which can end a session mid-task.
* **CPU**: a request of 2 CPUs and a limit of 4 CPUs, so a session can burst above the request during builds. The kernel throttles a container at its CPU limit rather than killing processes in it, so sessions at the limit run slower but keep running.

In a Kubernetes container spec, set those starting values with the following `resources` block:

```yaml theme={null}
resources:
  requests:
    cpu: "2"
    memory: 4Gi
  limits:
    cpu: "4"
    memory: 4Gi
```

Builds and tests are usually the largest and most variable part of a session's load, so run a representative build of your repository, measure its peak CPU and memory, and raise any starting value that leaves no room for the Claude Code process on top of that peak.

The runner uses `--capacity` to cap how many sessions it runs at once. It doesn't divide CPU or memory between them, so the sessions on a runner share the container's CPU and memory. To keep one session's memory use from ending the others, run one session per runner with [its own memory limit](#give-each-session-its-own-memory-limit).

* **One session per runner**: give each container one session's values. Use this sizing at `--capacity 1`, which the [hardening section](#harden-your-deployment) recommends, and for [on-demand runners](/docs/en/self-hosted-environments-configuration#on-demand-runners), where you set the values on the workload your [`spawn-runner` hook](/docs/en/self-hosted-environments-configuration#the-spawn-runner-hook) submits, such as a Kubernetes Job's pod template.
* **Several sessions per runner**: at a `--capacity` above one, multiply one session's values by the capacity, because up to that many sessions can run in the container at the same time, [idle ones included](#release-idle-sessions-on-a-fixed-fleet). The [Kubernetes](#kubernetes) and [Docker Compose](#docker-compose) recipes run `--capacity 4` with no CPU or memory limits, so add limits sized for the capacity you run.
* **Several runner containers on one host**: size the host for the sum of the runners' capacities, because each runner counts only its own sessions against `--capacity`:

  * **Memory**: multiply one session's memory by the sum, then add what the host's own processes use
  * **CPU**: multiply one session's CPU request by the sum. To let every session burst at once, multiply its CPU limit instead.

  Give each runner its own container. Use the [same `--base-dir` path](#keep-the-base-directory-and-capacity-identical-across-runners) in each, on storage that no other runner's container mounts, so that each runner has [its own working directory](#harden-your-deployment).

### Give each session its own memory limit

To stop one session from ending the others when memory runs out, run each runner at `--capacity 1` under its own memory limit, set to one session's memory:

* **In a container**: run one runner per container, and set the container's memory limit, such as `limits.memory` on Kubernetes, `--memory` on Docker, or `mem_limit` in a Compose file. Keep the sum of the containers' limits below the host's memory, because when the host itself runs out, the kernel can kill processes anywhere on the host.
* **Under systemd without a container**: set `MemoryMax` on the runner's unit, and run one runner per host, because runners that [use the same `--base-dir`](#keep-the-base-directory-and-capacity-identical-across-runners) on one filesystem share the repositories cloned there. For example, at `--capacity 1` with no `checkout` hook, their sessions on one repository can work in the same checkout at once. To run several runners on one host, give each a container.

When a container or unit reaches its memory limit, the kernel kills processes only inside it. If you set `--capacity` above one, the sessions share one limit. When they reach it, the kernel doesn't choose by session which processes to kill, so one session's memory use can end the others.

On Kubernetes, you can't separate the sessions with either value of the kubelet's `singleProcessOOMKill` setting. You can't cap a session's total memory with a memory `ulimit` in your [wrapper script](/docs/en/self-hosted-environments-configuration#wrapper-scripts) either. The kernel applies a value such as `ulimit -v` to each process separately.

### Leave room under process and thread limits

To size a process and thread limit, measure what one session needs and multiply it by the number of sessions that share the limit. When those sessions reach the limit, the kernel refuses new processes and threads, so commands, builds, and tests in any of them can fail. The refused call returns `EAGAIN`, whose standard message is `Resource temporarily unavailable`.

Suppose one session peaks at 300 processes and threads, and four sessions share the limit. Together they need 1,200, and with a limit of 2,400, you leave room for builds that need twice as much.

#### Where to set each limit

Each limit in this table counts threads as well as processes, and `pids.max` is the file that holds a cgroup's limit:

| Limit | Where you set it | What shares it |
| :- | :- | :- |
| `pids.max` on Kubernetes | `podPidsLimit` in the kubelet configuration of the nodes that run runners. You can't set it in a Pod spec. | The containers of one Pod |
| `pids.max` on Docker | `--pids-limit`, or `pids_limit` in a Compose file | One container |
| `pids.max` under systemd | `TasksMax` on the runner's unit | One unit |
| `ulimit -u` | The shell or service that starts the runner | Everything on the host that runs as the runner's user ID. Not enforced for root. |

When you don't set `TasksMax`, systemd applies `DefaultTasksMax`, which defaults to 15% of the lowest of `kernel.pid_max`, `kernel.threads-max`, and the root cgroup's `pids.max`.

#### Measure one session's peak

To get the numbers for your own runners, measure one session on its host, which on Kubernetes is the node:

**1. Start one runner alone**

Start one runner at `--capacity 1` with nothing else in its container or systemd unit, alone on its host and in its environment:

* **Its host**: use one that runs no other runner. You can then pick out its process in the next step.
* **Its environment**: make it the only runner there, for example in an environment you [create for the test](/docs/en/self-hosted-environments-quickstart#set-up-manually). Sessions are routed to an environment and not to a runner.

Don't start a session yet, because you need the directory from the next step before the build starts.

**2. Find the runner's cgroup directory**

On the host, not inside the container, find the runner's process ID, for example with `ps`. Read `/proc/<pid>/cgroup` for that ID:

* **A line contains `:pids:`**: the host uses cgroup v1, and the directory is `/sys/fs/cgroup/pids` followed by the text after `:pids:`
* **The only line starts with `0::`**: the host uses cgroup v2, and the directory is `/sys/fs/cgroup` followed by the text after `0::`

**3. Run a representative build and record the peak**

Run one session through a representative build, and take the peak from the runner's cgroup directory:

* **The directory has `pids.peak`**: read the file after the build finishes
* **The directory has no `pids.peak`**: read `pids.current` once a second while the build runs, and keep the highest value. A peak between two reads goes unseen, so treat that value as a low estimate.

**4. Multiply by the sessions that share the limit**

* **One runner's Pod, container, or unit**: multiply the peak by the runner's `--capacity`
* **A limit that several runners share**: multiply the peak by the sum of their capacities

Then add the peak of anything else that shares the limit, such as another container in the Pod.

**5. Set the limit above the result**

With a higher limit, you leave room for heavier builds, and with a lower one, you stop a fork bomb sooner.

#### Check a `pids.max` limit

* **Check whether `pids.max` was reached**: search the host's kernel log, for example with `dmesg`, for a line that contains `cgroup: fork rejected by pids controller in` and a cgroup's path. The kernel logs it only the first time it refuses a process or thread in that cgroup, so search the whole log.
* **See the limit in force**: read `pids.max` in the runner's cgroup directory and in each directory above it. The lowest value is the limit in force, and `max` means no limit at that level.

## Kubernetes

The runner serves `GET /healthz` on port 8080 by default, configurable with `--health-port`. After startup, the endpoint returns `200` whenever the process is alive, so the probes below detect a dead process, not a stuck one. To catch a runner that stopped polling, alert on the `last_poll_age_seconds` series from [`/metrics`](/docs/en/self-hosted-environments-reference#prometheus-metrics).

The Deployment below mounts the environment secret from a Kubernetes Secret, points the liveness and readiness probes at `/healthz`, and sets a 90-second termination grace period. See [Shutdown timing](#shutdown-timing) for why the grace period matters.

The manifest sets no CPU or memory `resources` on the runner container. Add a block sized for the capacity you run, as [Size CPU and memory for sessions](#size-cpu-and-memory-for-sessions) describes.

```yaml theme={null}
apiVersion: apps/v1
kind: Deployment
metadata:
  name: claude-runner
  namespace: claude-runners
spec:
  replicas: 3
  selector:
    matchLabels:
      app: claude-runner
  template:
    metadata:
      labels:
        app: claude-runner
        app.kubernetes.io/part-of: claude-code-self-hosted-runner
    spec:
      terminationGracePeriodSeconds: 90
      containers:
        - name: runner
          image: <your-registry>/claude-runner:latest
          args:
            - self-hosted-runner
            - --environment-secret-file
            - /etc/claude/environment-secret
            - --capacity
            - "4"
            - --base-dir
            - /workspace
          volumeMounts:
            - name: environment-secret
              mountPath: /etc/claude
              readOnly: true
          ports:
            - name: health
              containerPort: 8080
          readinessProbe:
            httpGet:
              path: /healthz
              port: 8080
            initialDelaySeconds: 5
            periodSeconds: 10
          livenessProbe:
            httpGet:
              path: /healthz
              port: 8080
            initialDelaySeconds: 30
            periodSeconds: 30
      volumes:
        - name: environment-secret
          secret:
            secretName: claude-runner-environment-secret
```

> [!NOTE]
>
> If the pod's events show the liveness probe failing during startup, raise its `initialDelaySeconds` or add a `startupProbe`. Nothing answers on the health port until the runner has registered and finished its startup checks. With the settings above, Kubernetes restarts a runner that isn't serving within about 90 seconds.

The Deployment above lives in a `claude-runners` namespace. Create the namespace first:

```bash theme={null}
kubectl create namespace claude-runners
```

Create the backing Secret from a local file holding the value you copied in the admin UI's [**Copy environment key** step](/docs/en/self-hosted-environments-quickstart#set-up-manually), so the secret never appears in your shell history. Run `(umask 077 && cat > ./environment-secret)`, paste the secret, press Enter, then Ctrl-D. Then create the Secret and delete the file:

```bash theme={null}
kubectl create secret generic claude-runner-environment-secret -n claude-runners --from-file=environment-secret=./environment-secret
```

## Docker Compose

The Compose service below restarts the runner whenever it exits, which covers both crashes and the normal exit after draining. A Docker restart policy restarts the same container with its writable layer intact, so the runner comes back on a reused filesystem rather than the fresh one the [hardening posture](#harden-your-deployment) recommends; use this recipe for evaluation, and for production either recreate the container per run or use an orchestrator that does.

Docker waits longer before each restart of a container that keeps exiting, up to a ceiling, so a runner that can't start doesn't keep restarting in a tight loop under this recipe. [When the runner exits](#when-the-runner-exits) describes what to check when that happens.

```yaml theme={null}
services:
  claude-runner:
    image: <your-registry>/claude-runner:latest
    command:
      - self-hosted-runner
      - --environment-secret-file
      - /run/secrets/environment-secret
      - --capacity
      - "4"
      - --base-dir
      - /workspace
    secrets:
      - environment-secret
    restart: always
    stop_grace_period: 90s

secrets:
  environment-secret:
    file: ./environment-secret
```

## Shutdown timing

> [!NOTE]
>
> These timings apply to runners. The `claude self-hosted-runner orchestrator` process has its own: see [Size `--shutdown-drain-sec` and the orchestrator's stop timeout](/docs/en/self-hosted-environments-configuration#size-shutdown-drain-sec-and-the-supervisors-stop-timeout-for-the-orchestrator).

At startup, each runner logs how long it can need after `SIGTERM` to shut its sessions down cleanly, such as `This runner needs up to 80s` at default settings. Your stop timeout is how long your process supervisor waits after `SIGTERM` before it kills the runner. Set it to at least the logged time:

* **Kubernetes**: `terminationGracePeriodSeconds`. Kubernetes defaults to 30 seconds, so without this setting it can stop the pod before the runner finishes.
* **Docker Compose**: `stop_grace_period`

On `SIGTERM`, the runner stops accepting new sessions. It then begins a graceful shutdown, called a drain, unless you set [`--defer-shutdown-max-min`](#defer-the-drain-past-the-first-signal) to delay it. The drain has three steps:

1. The runner waits up to [`--drain-wait-sec`](/docs/en/self-hosted-environments-reference#runner-cli-flags) seconds, `0` by default, for turns still running to finish.
2. It terminates each session's process tree, including any command Claude was still running, but not [a process still running after its shell command exited](#processes-a-stopped-session-leaves).
3. It runs the [`post-session` lifecycle hook](/docs/en/self-hosted-environments-configuration#post-session).

The logged time is the sum of these values:

* `--drain-wait-sec` for step 1, 0 seconds by default
* [`--session-stop-grace-sec`](/docs/en/self-hosted-environments-reference#runner-cli-flags) for step 2, 5 seconds by default
* [`--post-session-hook-timeout-sec`](/docs/en/self-hosted-environments-reference#runner-cli-flags) for step 3, 60 seconds by default
* A fixed 15 seconds of headroom
* 30 more seconds when [`--push-outcome-on-release`](/docs/en/self-hosted-environments-reference#runner-cli-flags) is set

Allow more time if you set either of these flags:

* **With [`--retire-at`](/docs/en/self-hosted-environments-reference#runner-cli-flags)**: leave enough time between the retire time and the time the host stops for typical turns to finish, plus the wait for background tasks that [Runner lifecycle](/docs/en/self-hosted-environments#runner-lifecycle) describes, plus the logged time. Compute the retire time at each launch, for example `date +%s` plus the runner's intended lifetime.
* **With [`--defer-shutdown-max-min`](#defer-the-drain-past-the-first-signal)**: the stop timeout must also cover the time before the drain starts. See [Size the stop timeout](#size-the-stop-timeout).

### Let running turns finish before a restart

To let running turns finish before a rolling restart, set `--drain-wait-sec` and raise your stop timeout. With the default wait of `0`, a restart cuts off any turn that's still running, and the session resumes on another runner without its [unpushed work](#resumed-sessions-lose-unpushed-work).

Choose the wait first, because the stop timeout has to cover it:

* **`--drain-wait-sec`**: about as long as the turns and background tasks you want to let finish. The wait ends early if they finish first.
* **Your stop timeout**: at least that wait plus 80 seconds at default settings. For example, with `--drain-wait-sec 120`, replace the `90` in the [Kubernetes](#kubernetes) or [Docker Compose](#docker-compose) recipe with `200`.

If you changed other [shutdown settings](#shutdown-timing), start one runner with your flags. Use at least the number in its startup line `This runner needs up to`, which includes the wait. With `--defer-shutdown-max-min` set, use the [larger number](#size-the-stop-timeout) that the runner prints next.

> [!WARNING]
>
> If the stop timeout runs out during the wait, your host kills the runner with work still running. Its sessions get no `post-session` hook. The runner also doesn't deregister, so the control plane can take a few minutes and sometimes longer to requeue them.

### Post a status message before a restart

Before a restart that will interrupt sessions, have an [Owner](/docs/en/cloud-environments#organization-shared-environments) post a status message on the environment from the [**Cloud environments** admin page](https://claude.ai/admin-settings/cloud-environments). At [claude.ai/code](https://claude.ai/code), members see the message in their sessions in that environment. Have the Owner set an expiry with the post, or remove the message once the runners are back.

### Defer the drain past the first signal

Set [`--defer-shutdown-max-min <n>`](/docs/en/self-hosted-environments-reference#runner-cli-flags) if you want a runner you're restarting to go on serving the sessions it holds for up to `n` minutes, instead of draining them on the first signal. On the first `SIGTERM` or `SIGINT`, the runner stops taking new work and goes on serving the sessions it holds. It keeps polling so that the control plane doesn't requeue those sessions. Requires Claude Code v2.1.238 or later.

#### What happens to the sessions the runner holds after the first signal

In the first two stages that follow the signal, the runner releases sessions, and a released session resumes on a fresh runner when its user sends their next message. Counting from the first signal, the runner moves through three stages:

* **For the first `n` minutes**: the runner serves its sessions normally and keeps enforcing `--startup-timeout-min` and `--kill-session-after-min`. If you also set [`--release-idle-session-min`](/docs/en/self-hosted-environments-reference#runner-cli-flags), the runner releases any session whose user has been idle that long, unless you [hold that session](#keep-an-idle-session-while-its-processes-run). Without the flag, idle sessions stay on the runner.
* **When the `n` minutes run out**: the runner releases every session it still holds, idle or not. The runner waits for a mid-turn session's turn to end, and up to 60 seconds more for a turn's background tasks, before releasing that session.
* **When the post-release grace runs out**: the runner drains whatever sessions it still holds, and the control plane requeues each drained session to another runner right away. The post-release grace starts when the `n` minutes run out and is 75 seconds at defaults. If you set `--drain-wait-sec` above 60 seconds, the post-release grace is `--drain-wait-sec` plus 15 seconds instead.

At any stage, the runner exits 0 as soon as no sessions remain on it. To [drain](#shutdown-timing) immediately, send a second signal during the first two stages. Once a drain is under way, the next signal force-exits the runner.

#### Size the stop timeout

With `--defer-shutdown-max-min <n>` set, give your host's stop timeout at least the sum of the `n` minutes, the post-release grace, and the [drain](#shutdown-timing). With default settings the post-release grace is 75 seconds and the drain takes up to 80 seconds, so allow `n` minutes plus 155 seconds. The runner prints this sum at startup, after `Size the stop timeout to at least`.

If the stop timeout runs out before the runner finishes, the sessions it still holds miss their `post-session` hook. If you can't give the stop timeout that sum, leave `--defer-shutdown-max-min` unset so the runner drains on the first signal instead.

### What reaches a running post-session hook

The `post-session` hook and the Claude session child each run in their own POSIX process group, separate from the runner's, so stop mechanisms reach them differently:

* **A `SIGTERM` while the runner is already draining**: force-exits the runner immediately, skipping whatever remains of the drain. Without [`--defer-shutdown-max-min`](#defer-the-drain-past-the-first-signal), that is the second `SIGTERM` the runner receives. Nothing signals a mid-run `post-session` hook, so on a bare host where an init process adopts orphans, it finishes on its own, but unsupervised: its timeout budget no longer applies, and a write to the closed log pipe can kill it with `SIGPIPE`, so a hook that needs to survive a forced exit there should redirect its own output to a file. In the container recipes on this page the runner is the container's PID 1 and its exit ends the container, and under systemd's default `KillMode=control-group` the cgroup-wide kill reaches the hook too, as the **Cgroup-wide kills** entry describes; in both, treat a forced exit as fatal to the hook and rely on the grace period instead.
* **Process-group-wide signals**, such as `kill -- -<pid>` in a wrapper script, shell job control, or a group-wide watchdog: reach the runner and a mid-`checkout`-hook subprocess, which stays group-attached deliberately, but not a mid-run `post-session` hook or the session child.
* **Cgroup-wide kills**, such as systemd's default `KillMode=control-group` or the `SIGKILL` Kubernetes delivers to the whole container when `terminationGracePeriodSeconds` expires: reach everything, including the hook. Process-group isolation doesn't protect against these, which is why the grace period must cover the whole drain.
* **The hook's own timeout**: when a hook exceeds `--post-session-hook-timeout-sec`, the runner sends `SIGTERM` to the hook's whole process group, then `SIGKILL` two seconds later, so a worker the hook forked, such as tar, rsync, or git, terminates with the wrapper shell instead of surviving as an orphan. The runner's supervision ends once the hook's stdio closes: a worker that redirected its own output to a file and outlives the `SIGTERM` stage is past the runner's reach.

When the drain starts, and again on a forced exit, the runner logs how many `post-session` hooks are still running, so you can tell a quiet drain from one that's mid-snapshot.

## Keep the base directory and capacity identical across runners

If a runner dies mid-session, the server requeues the session and another runner in the environment picks it up. That runner derives the checkout path from its own `--base-dir` and `--capacity`: `--capacity 1` checks out directly under `--base-dir`, and a `--capacity` above `1` uses per-session worktrees instead. When runners in the same environment use different values for either flag, the resumed session's working directory changes, and absolute paths the agent recorded earlier, in edits, tool calls, or its own notes, point at a location that no longer exists.

Use the same `--base-dir` and `--capacity` on every runner in an environment, and don't use a per-host value such as an instance ID or hostname. Pass both flags explicitly, as the [Kubernetes](#kubernetes) and [Docker Compose](#docker-compose) recipes do, so that neither value depends on a default.

The base directory defaults to `/workspace`, with the exception the [`--base-dir` reference row](/docs/en/self-hosted-environments-reference#runner-cli-flags) records. The runner needs write access to it. At startup, before registering, the runner creates the directory and confirms it can write to it, and exits with `cannot create or write to base directory` when it can't. A runner started as root creates the default `/workspace` itself. For a non-root runner, create the directory and give the runner's user ownership before starting the runner, or point `--base-dir` at a directory that user already owns.

## Reuse a pre-warmed checkout

For large repositories, the clone can dominate session startup. To skip the cold clone, supply a clone yourself at the path where the runner keeps its own. With no [`checkout` hook](/docs/en/self-hosted-environments-configuration#checkout), the runner keeps one canonical clone per repository at `<base-dir>/<repo-owner>/<repo>` and reuses it across sessions:

* **At `--capacity 1`**: the runner fetches the requested ref, detaches `HEAD`, and resets hard to it, which is near-instant when little has changed.
* **At a `--capacity` above one**: the runner fetches into that clone, then checks out a separate worktree from it for each session. A pre-warmed clone saves the download but not the checkout.

Supply the clone in the image or on a persistent volume:

* **Clone in the image**: build the clone into your runner image at that path. Every fresh container then starts with the warm clone without reusing a disk.
* **Clone on a persistent volume**: on runners you pre-lock to one user's account with [`--lock-to-account`](/docs/en/self-hosted-environments-reference#runner-cli-flags), point `--base-dir` at a persistent volume, so the disk only ever serves that account. A pre-locked runner never picks up Claude Tag channel sessions, so this option doesn't apply to runners that serve them.

To use a clone outside `--base-dir`, pass its real path to [`--repository-folder`](/docs/en/self-hosted-environments-reference#runner-cli-flags) at `--capacity 1`, such as `--repository-folder acme/api=/volumes/warm/api`. The runner resets the clone's tracked files for each session. Give each runner its own copy, at the same path on every runner. Start each runner on a fresh copy, or pre-lock a fixed-fleet runner with `--lock-to-account`.

What the reuse path does and doesn't guarantee:

* **Clone depth**: build the clone without `--depth`, with or without `--single-branch`. The runner never passes `--depth` when it fetches into a clone with an `origin` remote, even if you set [`CLAUDE_RUNNER_FETCH_DEPTH`](/docs/en/self-hosted-environments-reference#environment-variable-only-settings). With a full clone, each session downloads only the commits the clone lacks. With a shallow clone, a session on a branch that forked before the clone's oldest commit downloads that branch's whole history.
* **Untracked files persist**: at `--capacity 1`, when the runner keeps the clone, untracked files from the locked owner's earlier sessions remain in it after the reset.
* **Per-session directories persist too**: alongside the checkout, the runner creates entries such as these under `<base-dir>/_sessions/` for each session:

  * The session's Claude config directory, with a local copy of the conversation transcript
  * The session's uploaded files, when it has any
  * The session directory, with whatever Claude wrote in it and any leftover worktree or `checkout` hook checkout

  By default the runner leaves these in place when the session ends, so on a disk that outlives the runner process they accumulate. Every session runs as the runner's own user, so any later session that disk serves can read them. If you keep a persistent `--base-dir`, size the volume for that growth. The same applies to any setup that restarts the runner on the same filesystem, including the [Docker Compose recipe](#docker-compose).
* **With `--remove-session-state`, per-session directories don't persist**: start the runner with [`--remove-session-state`](/docs/en/self-hosted-environments-reference#runner-cli-flags) to have it delete each session's per-session directories as the session ends. The deletion is best-effort: the directories stay when the runner is killed before its cleanup runs. The canonical clone and files a session wrote elsewhere on the host, such as the temporary directory, stay regardless.
* **With the git proxy, the reset becomes a checkout**: with [`--use-anthropic-git-proxy`](#use-the-anthropic-git-proxy), the runner sanitizes the clone's `.git/` before each session. It keeps the object store and shallow state, and deletes the index. Without the index, each session starts with a full working-tree checkout instead of a near-instant reset. The runner still fetches into the existing clone rather than cloning the repository again. Submodule pre-warms aren't supported under the proxy.
* **With the git proxy, a `reftable` pre-warm loses its refs**: when the runner sanitizes `.git/` before each session, it keeps `.git/refs/` and removes the `.git/reftable/` directory. A clone pre-warmed in git's `reftable` ref format loses its refs that way, so pre-warm the clone in git's `files` ref format instead.
* **Behind a self-hosted Agent Proxy, a runner that takes another session clones again**: this applies without `--use-anthropic-git-proxy`, at `--capacity 1` with `--drain-grace-sec` above its default of `0`. When the next session starts, the runner deletes an HTTPS clone in `--base-dir`, including untracked files and a clone that you supplied. It then clones again through the [self-hosted Agent Proxy](/docs/en/self-hosted-agent-proxy).
  * Have sessions push their work before they end.
  * To keep your clone, move it outside `--base-dir` and pass its path to the runner's [`--repository-folder` flag](/docs/en/self-hosted-environments-reference#runner-cli-flags).
* **Long clones time out**: if a clone or fetch takes over 30 minutes, the session fails to start.

### Confirm that the runner uses your clone

To confirm that the runner uses your clone, start it with [`--log-level debug`](/docs/en/self-hosted-environments-reference#runner-cli-flags) and start a session on the repository. The runner logs `Prefetched repo found at` and the clone's path. If it logs `No prefetched repo, fresh init at` instead, it found no usable clone at the path in that line. Check that your clone is at that path, owned by the runner's user, with a remote named `origin`.

If the runner finds your clone and sessions still start slowly, check whether the clone is shallow.

## Prepare your runners for a Claude Code update

Before you update runners to Claude Code v2.1.345 or later, update one runner in a [test environment](/docs/en/self-hosted-environments-quickstart#set-up-an-environment-and-runner), and check that a session can commit, push, and resume. Make the changes that match your setup before you update the rest:

* **Company root certificates**: v2.1.347 checks them more strictly. If your test runner can't register, get the certificate reissued and replace the old copy.
* **Unsaved work**: save it in your `post-session` hook for [every exit reason](/docs/en/self-hosted-environments-configuration#post-session). If you use [`--push-outcome-on-release`](/docs/en/self-hosted-environments-reference#runner-cli-flags), give each session a new disk.
* **Amazon Bedrock or Google Cloud settings**: delete them from the runner image's managed settings file unless you want sessions to bill your cloud account.
* **Hooks that block tool calls**: if you use [`--trust-workspace false`](/docs/en/self-hosted-environments-reference#runner-cli-flags), which ignores a repository's hooks, add them to [managed settings](/docs/en/managed-settings#choose-a-delivery-mechanism). Use the runner image's file, and server-managed settings if you have them.
* **Wrapper scripts, for Claude Code or `git`**: pass on every argument you don't block on purpose, and every environment variable except your own secrets. If sessions use your own API key or an LLM gateway, keep your Claude Code wrapper's list of variables. Add `CLAUDE_CODE_IGNORE_PERSISTED_TRUST` and those that [v2.1.339](/docs/en/changelog#2-1-339) and [v2.1.341](/docs/en/changelog#2-1-341) name. Update any copy of Claude Code that it starts.

For other changes, such as to the sandbox, plugins, and permission rules, see the [changelog](/docs/en/changelog).

## Pin the version

Each session's child process runs the runner's own binary by default, and the runner turns off auto-update inside the sessions it spawns. With that default, every session runs the version you installed on the host or built into the image. A host-level update takes effect the next time the runner starts.

Choose which version your sessions run and when it changes:

* **Before you pin a version**: check that it supports every model that your sessions use, such as [v2.1.354 or later for the 5.6 models](/docs/en/model-config#model-aliases). If a model requires a newer version, the server rejects requests for it with [Claude Code does not support this model](/docs/en/errors#claude-code-does-not-support-this-model), which names the minimum version.
* **To hold a fleet on one version**: build the image with a pinned version, or on a bare host [install a specific version](/docs/en/setup#install-a-specific-version) and [disable auto-updates](/docs/en/setup#disable-auto-updates)
* **To upgrade a fixed fleet**: read the [changelog](/docs/en/changelog) entries between your version and the one you're installing, then install the newer version or rebuild the image and restart the runners
* **To upgrade on-demand runners**: read the [changelog](/docs/en/changelog) entries between your version and the one you're installing, then change the image your [`spawn-runner` hook](/docs/en/self-hosted-environments-configuration#the-spawn-runner-hook) starts. Each new runner gets the new version. A runner that's already up, including a standby runner that [`--min-idle`](/docs/en/self-hosted-environments-reference#orchestrator-cli-flags) started, keeps its version until it exits. Don't restart it, because its work order is single-use.
* **If sessions start a different binary**: if you use [`--exec-path`](/docs/en/self-hosted-environments-reference#runner-cli-flags) or a [`command` hook](/docs/en/self-hosted-environments-configuration#command) to start a Claude Code binary other than the runner's own, sessions run that binary's version. Update that binary when you update the runner.
* **Plugins**: plugin marketplaces don't auto-update either; set `FORCE_AUTOUPDATE_PLUGINS=1` in the runner's environment to let plugins auto-update while the binary stays pinned

### Update runners for auto mode

Auto mode's checks are moving from Claude Code to the server. Update runners before [February 16, 2027](/docs/en/auto-mode-classifier-billing#when-the-fallback-ends). First try these steps on one runner in its own [test environment](/docs/en/self-hosted-environments-quickstart#set-up-an-environment-and-runner).

If you use [on-demand runners](/docs/en/self-hosted-environments-configuration#on-demand-runners), make these changes in the image and environment variables that your `spawn-runner` hook uses. Don't restart these runners. Wherever these steps say to restart, start a new session on a newly started runner instead.

1. **Check your gateway.** If you use a proxy or gateway, make sure it [passes auto mode's checks through](/docs/en/auto-mode-classifier-billing#make-the-session-eligible).
2. **Update Claude Code** to the [latest version](#pin-the-version) (v2.1.345 at minimum), including on runners with server-side checks on.
3. **Remove settings that turn the checks off:**
   * `CLAUDE_CODE_AUTO_MODE_SERVER=0`
   * `CLAUDE_CODE_DISABLE_EXPERIMENTAL_BETAS=1`. If your gateway or cloud provider needs this, keep it and set `CLAUDE_CODE_AUTO_MODE_SERVER=1` in the runner's environment, or in managed settings if you set it there.

     If sessions call the Anthropic API directly or through `HTTPS_PROXY`, remove `CLAUDE_CODE_DISABLE_EXPERIMENTAL_BETAS` once any proxy accepts [beta features](/docs/en/llm-gateway-protocol#disable-pre-release-capabilities), because `CLAUDE_CODE_AUTO_MODE_SERVER=1` doesn't override it there.
4. **Copy connection settings from your repositories to your runners.** After the checks move to the server, auto mode can't use connection settings that come only from a repository's [Claude Code settings](/docs/en/settings#settings-files-and-who-they-affect). If yours set any of these and you trust them, set them on the runner too, where they apply to every repository:

   * **Amazon Bedrock or Google Cloud:** [follow this guide](/docs/en/self-hosted-environments-configuration#send-model-requests-to-bedrock-or-agent-platform).
   * **A proxy or certificates** (such as `HTTPS_PROXY` or `NODE_EXTRA_CA_CERTS`): add them to the runner's environment variables.

   Don't set a gateway address (`ANTHROPIC_BASE_URL`) on the runner, because the runner overwrites it.
5. **Check your [wrapper script](/docs/en/self-hosted-environments-configuration#wrapper-scripts).** If it passes only certain environment variables to Claude Code, add `CLAUDE_CODE_AUTO_MODE_SERVER` and any you set in step 4.
6. **Restart the runner when it's idle,** and [confirm that server-side checks are on](#check-auto-mode-server-review). This test won't tell you if you missed step 4. If the runner logs `Claude Code started without`, follow its advice.

**Update your other runners** the same way. Before you restart them, have sessions [push their work](#resumed-sessions-lose-unpushed-work).

**If sessions break,** have them push their work, undo these changes, and restart the runner when it's idle. This works only until February 16.

## Scale the fleet

Your orchestrator decides when to add or remove runners. Because of the [one-owner-per-runner lock](/docs/en/self-hosted-environments#runner-lifecycle), the minimum replica count is the number of users and Claude Tag agents you expect to be active concurrently; `--capacity` controls parallelism within one owner's sessions, not across owners.

Two scaling approaches are available:

* **Fixed fleet**: run a static set of runner replicas and scale on the [Prometheus metrics](/docs/en/self-hosted-environments-reference#prometheus-metrics) each runner serves
* **On-demand runners**: run the `claude self-hosted-runner orchestrator` subcommand, which polls Anthropic for sessions that are queued with no runner available and invokes your `spawn-runner` hook to boot one per session. See [On-demand runners](/docs/en/self-hosted-environments-configuration#on-demand-runners).

### Release idle sessions on a fixed fleet

If sessions stay queued on a fixed fleet while every runner is online, idle sessions may be the cause. By default, a session keeps its slot after its turn finishes, and its runner stays locked to that session's [owner](/docs/en/self-hosted-environments#key-concepts). Other owners' sessions can't use that runner's free slots. If your team's [cloud scheduled task](/docs/en/routines) starts a new session at each run, its idle sessions can fill every slot.

To check, read `claude_code_self_hosted_runner_session_idle_seconds` in each runner's [Prometheus metrics](/docs/en/self-hosted-environments-reference#prometheus-metrics). Each session a runner holds has its own series: `0` while the session is busy, otherwise the seconds since it went idle. Choose the idle time you'd allow: longer than the pauses people take mid-task, and short enough that each run is released before the scheduled task's next one starts. Compare the series with it.

* **Series above that time, such as `1800` for 30 minutes**: idle sessions hold those slots, so set `--release-idle-session-min`
* **Every series below it**: no session has been idle that long. Add runners, or set [`--kill-session-after-min`](/docs/en/self-hosted-environments-reference#runner-cli-flags) for [sessions that never go idle](#some-sessions-don’t-count-as-idle).
* **A runner with no series**: no session holds it. See **Sessions stay queued** under [Troubleshooting](#troubleshooting).
* **A runner whose metrics don't answer**: its process may have exited. See **An environment that looks healthy** under [When the runner exits](#when-the-runner-exits).

To release idle sessions, start every runner with [`--release-idle-session-min`](/docs/en/self-hosted-environments-reference#runner-cli-flags) and that time in minutes, such as `--release-idle-session-min 30`. The runner then releases any session that stays idle that long, whether a scheduled task or a person started it, unless you [hold it for processes it left running](#keep-an-idle-session-while-its-processes-run).

* **Unpushed work**: a released session resumes at its next message, without the work it hadn't pushed. To keep its commits, see [Resumed sessions lose unpushed work](#resumed-sessions-lose-unpushed-work).
* **Runner exits**: a runner that releases its last session starts a [normal exit](#when-the-runner-exits). Have your supervisor restart it on a fresh filesystem, as [Harden your deployment](#harden-your-deployment) describes.
* **Sessions that never go idle**: also set [`--kill-session-after-min`](/docs/en/self-hosted-environments-reference#runner-cli-flags), because [some sessions don't count as idle](#some-sessions-don’t-count-as-idle)

### Keep an idle session while its processes run

To keep an idle session until processes it left on your host finish, such as `nohup` jobs, start the runner with [`--hold-idle-file`](/docs/en/self-hosted-environments-reference#runner-cli-flags) and keep touching that file from the host. Requires Claude Code v2.1.311 or later.

These steps assume a non-root runner on a host. If your runner runs as `root`, its sessions can touch the file themselves, so run it as a dedicated user first.

**1. Create a directory for the file**

Create a local directory, such as `/var/lib/claude-hold`, with mode `755`, owned by a user other than the runner's, such as `root`. The runner and its sessions share one OS user, so check that this user can't write to the directory or its parent directories.

**2. Start the runner**

From your shell, start the runner with `--hold-idle-file`, `--release-idle-session-min`, and `--max-hold-min`. Point `--hold-idle-file` at a regular file in that directory. Replace `<writable-dir>` as the [quickstart](/docs/en/self-hosted-environments-quickstart#set-up-manually) describes.

This example releases idle sessions after 30 minutes and releases a held session at most 4 hours after it went idle:

```bash theme={null}
claude self-hosted-runner \
  --environment-secret-file /etc/claude/environment-secret \
  --base-dir '<writable-dir>' \
  --release-idle-session-min 30 \
  --hold-idle-file /var/lib/claude-hold/hold-idle \
  --max-hold-min 240
```

Set [`--max-hold-min`](/docs/en/self-hosted-environments-reference#runner-cli-flags), the cap on a hold, above `--release-idle-session-min`, or nothing is held.

**3. Touch the file while the processes run**

While the processes run, `touch` the file from the host as the directory's owner, more often than every three minutes. The first `touch` creates the file. For example, add this line to `root`'s crontab:

```text theme={null}
* * * * * pgrep -x nightly-build > /dev/null && touch /var/lib/claude-hold/hold-idle
```

The line runs once a minute and touches the file while any process named `nightly-build` runs, so a session that starts one stays held up to the cap. Replace the `pgrep` check with however your host finds what sessions left running.

The check must stop matching when they finish, or every idle session on that runner stays held until the cap.

**4. Confirm the hold**

While the processes run, check that the file's modification time stays under three minutes old.

When a session's idle time runs out, look for `idle release held` in the runner's log. If you don't see it, read `leftover-hold=` in the `watchdog config` line that the runner logs at startup, which shows the file and cap, or why nothing is held.

Three minutes after the last `touch`, the hold ends. Within about a minute more, the log shows `idle release no longer held` and the runner releases the session.

Even while the file keeps changing, a hold can end, in cases such as these:

* **Past the cap**: `--max-hold-min` runs out. To hold longer, raise it
* **Forced releases**: you set [`--retire-at`](/docs/en/self-hosted-environments-reference#runner-cli-flags), [`--defer-shutdown-max-min`](/docs/en/self-hosted-environments-reference#runner-cli-flags), or [`--kill-session-after-min`](/docs/en/self-hosted-environments-reference#runner-cli-flags), and that limit arrives. To hold longer, set a later limit

## Known issues and limitations

The following are the limitations in this release, with workarounds where one exists.

### Connector traffic leaves your network

Anthropic calls connector tools from its own infrastructure rather than from your runner. Connector tools are the claude.ai connectors, such as GitHub, Slack, and Linear. When Claude uses a connector in a self-hosted session, that traffic goes through `api.anthropic.com` rather than originating inside your network boundary.

To keep a connector out of self-hosted sessions, filter it with the [`allowedMcpServers` and `deniedMcpServers` policy settings](/docs/en/managed-mcp#policy-based-control-with-allowlists-and-denylists). Claude Code applies these settings to the connectors Anthropic delivers as well as to the servers you seed from the runner host and the servers users add, so if you deploy an allowlist for other servers, Claude Code blocks delivered connectors too. To keep connectors available alongside a URL-based allowlist, add entries that match the Anthropic proxy paths for delivered connectors:

* `https://api.anthropic.com/v2/ccr-sessions/*`
* `https://api.anthropic.com/v1/code/sessions/*`
* `https://api.anthropic.com/v1/code/mcp/*`

If tool traffic must stay inside your network, run the equivalent tools as local MCP servers on the runner image instead. See [MCP servers](/docs/en/self-hosted-environments-configuration#mcp-servers).

### Some sessions don't count as idle

While a session doesn't count as idle, it keeps its slot past the `--release-idle-session-min` limit, so also set `--kill-session-after-min`.

A session counts as idle after its turn ends or while its turn waits on its user, but not in cases such as these:

* Its turn has ended and it isn't waiting on its user, but a background task keeps running
* Its turn waits on an approval that a non-MCP tool requests while that tool runs
* Its turn waits on an MCP server's [`elicitation/create` request](/docs/en/mcp#respond-to-mcp-elicitation-requests)

`--kill-session-after-min` is a backstop for runaway sessions. On a runner on v2.1.260 or later, a session that reaches the limit isn't terminated outright. The runner gives it a grace window, 15 minutes by default, which you can change with [`SELF_HOSTED_RUNNER_MAX_LIFETIME_GRACE_MS`](/docs/en/self-hosted-environments-reference#environment-variable-only-settings):

* If the session is waiting on its user, the runner releases it. If its turn has ended and it holds only background tasks, the runner waits up to 60 seconds for those tasks to finish and then releases it. The session resumes when its user sends their next message.
* If a turn is still running, the runner waits for the turn to finish, or for the session to next wait on its user, and then releases it.
* If the session is still on the runner when the grace window ends, the runner terminates it, and any running turn's work is lost. For example, a session can stay on the runner until then if its turn waits on an approval that a non-MCP tool requests while that tool runs. A session can also stay there while its turn waits on an MCP server's `elicitation/create` request.

A released session resumes from a fresh clone, so work it hadn't pushed is gone either way; see [Resumed sessions lose unpushed work](#resumed-sessions-lose-unpushed-work). Before v2.1.260, the runner terminated every session at the limit, after waiting at most the grace window for a running turn to finish.

Set the flag above your longest expected session, such as `--kill-session-after-min 480` for 8 hours. To free slots from conversations that go idle, use `--release-idle-session-min` instead.

### Resumed sessions lose unpushed work

A session that resumes on a fresh runner loses the work it hadn't pushed, because that runner clones the repository again from its starting branch.

To keep committed work, set [`--push-outcome-on-release`](/docs/en/self-hosted-environments-reference#runner-cli-flags) on every runner in the environment. A runner with the flag makes a best-effort push of the session's outcome branches before it releases, and the resumed session starts from those commits. A runner without it resumes the session from its starting branch. The push uses the runner host's own git credentials, including on a runner that uses [Anthropic-managed git](#use-the-anthropic-git-proxy).

> [!WARNING]
>
> Before you set the flag, restrict who can push to `claude/*` refs on the source remote. On resume, the runner fetches the previously pushed branch without verifying who pushed it.
>
> Behind a self-hosted Agent Proxy, see [Git and GitHub limits behind a self-hosted Agent Proxy](/docs/en/self-hosted-agent-proxy-deploy#git-and-github-limits-behind-a-self-hosted-agent-proxy) first.

Even with the flag set, save this work another way:

* **Uncommitted changes**: these are still lost. See [Prompt sessions to push their work](/docs/en/self-hosted-environments-configuration#prompt-sessions-to-push-their-work).
* **Repositories checked out via a [`checkout` lifecycle hook](/docs/en/self-hosted-environments-configuration#checkout)**: these aren't pushed. Snapshot them from the [`post-session` hook](/docs/en/self-hosted-environments-configuration#post-session).
* **Commits in a session that someone archives or deletes, or whose runner they release from the session's menu**: don't count on the flag's push. To save them, push `HEAD` to a rescue branch from a [`post-session` hook](/docs/en/self-hosted-environments-configuration#post-session). The example there pushes only after a snapshot commit, so make yours push even when nothing is uncommitted.

### Additional limitations

* **A command cut off by a lost runner can run again**: when the session resumes on another runner, Claude sees the interrupted tool call with a result saying its outcome is unknown.
* **A repository added mid-session can fail to clone**: Claude clones it with `git clone` over HTTPS. On a runner without [`--use-anthropic-git-proxy`](#use-the-anthropic-git-proxy), the clone fails with a git authentication error if nothing on the host can read the repository.
  * **When you create a session**: select every repository it needs, so the runner or your `checkout` hook clones them instead of Claude.
  * **If the clone fails**: see [Configure git](#configure-git) for ways to give sessions access to the repository.
  * **When the session resumes**: a [`checkout` hook](/docs/en/self-hosted-environments-configuration#checkout) runs for the added repository too, with [`CLAUDE_RUNNER_REPO_REF`](/docs/en/self-hosted-environments-configuration#checkout) empty, so make your hook handle that.
* **Some connectors don't appear in self-hosted sessions**: a connector you haven't yet connected in claude.ai Settings isn't listed in a self-hosted session. Connect it in Settings first. Start a fresh session to pick up a newly added connector.

### Report an issue

For issues with self-hosted environments, contact your Anthropic account team.

## Troubleshooting

For guided diagnosis, run the doctor subcommand on the runner host. The doctor subcommand starts an interactive Claude Code session with the runner's logs and state attached. Sign in with `claude auth login` on that host first so the session can query your environment, its runners, and its queued sessions. Without that sign-in, for example when the host authenticates with an API key, it's limited to the local health endpoint, metrics, and the runner's log, and it reads the log only if you started the runner with `--log-file`.

```bash theme={null}
claude self-hosted-runner doctor
```

Common issues:

* **Runner doesn't appear in the environment**: confirm the host can reach `api.anthropic.com` over HTTPS and the environment secret is current. The runner logs `[runner:fatal]` with the rejection reason on auth failure.
* **Runner exits at startup with `cannot create or write to base directory`**: the runner can't create or write to `--base-dir`, which defaults to `/workspace`. Fix the directory's ownership or point `--base-dir` at a writable path, as described in [Keep the base directory and capacity identical across runners](#keep-the-base-directory-and-capacity-identical-across-runners). If the runner instead logs `[runner:fatal]` saying the base directory check timed out, the directory is on a hung NFS or CSI mount. Check mount health rather than permissions. The runner prints both of these startup failures to stderr before it opens `--log-file`, so look for them in the terminal or your platform's container logs rather than the log file. Before v2.1.225, the runner didn't check the base directory at startup, and this misconfiguration failed sessions after pickup instead.
* **Runner exits at startup with `RegisterRunner failed:` and a TLS certificate error**: the error can be `self signed certificate in certificate chain`, for example. The runner doesn't trust the certificate authority (CA) behind the certificate it received, as happens behind a TLS-inspecting proxy. Set [`NODE_EXTRA_CA_CERTS`](/docs/en/network-config#custom-ca-certificates) in the runner's environment to a PEM file with the proxy's root CA.

  You don't set it again for sessions, which inherit it. Git doesn't read it: for clones through that proxy, set [`GIT_SSL_CAINFO`](#trust-a-private-certificate-authority-with-anthropic-managed-git) too.
* **Your start script prints a write error containing `Resource temporarily unavailable` and exits**: your script shares its stdout or stderr with the `claude self-hosted-runner` or [orchestrator](/docs/en/self-hosted-environments-configuration#on-demand-runners) process it starts, which has switched that shared pipe or socket to non-blocking mode. When the pipe is full, a write from your script fails with this operating-system error instead of waiting, and under `set -e` the script exits.

  To stop the error, send the runner's or orchestrator's output to a file that your script's user can create. Append `>> "$HOME/claude-runner.log" 2>&1` to the command that starts it, ahead of any `&` that backgrounds it, and replace `<writable-dir>` as the [quickstart](/docs/en/self-hosted-environments-quickstart#set-up-manually) describes:

  ```bash theme={null}
  claude self-hosted-runner --environment-secret-file /etc/claude/environment-secret --base-dir '<writable-dir>' >> "$HOME/claude-runner.log" 2>&1
  ```

  Your script's own output still goes where it went before, while what the runner writes to stdout and stderr, its startup errors included, goes to that file. Use this shell redirect rather than [`--log-file`](/docs/en/self-hosted-environments-reference#runner-cli-flags) alone, which mirrors the log to a file while the runner keeps writing to stdout and stderr. If you already pass `--log-file`, keep it as well, because the redirect doesn't change what that file receives.
* **Orchestrator logs `poll failed:` with a TLS certificate error and keeps retrying**: the orchestrator doesn't trust the CA behind the certificate it received, as happens behind a TLS-inspecting proxy. Set [`NODE_EXTRA_CA_CERTS`](/docs/en/network-config#custom-ca-certificates) in the orchestrator's environment to a PEM file with the proxy's root CA. Set it for the runners your `spawn-runner` hook starts too.

  For example, a line can end `poll failed: self signed certificate in certificate chain — retrying in 1s`, with the TLS library's words between the colon and the dash. To confirm the fix, check that `connected` is `true` in the orchestrator's [`/healthz`](/docs/en/self-hosted-environments-reference#health-endpoint) body.
* **Sessions stay queued**: every online runner may be locked to a different owner. Check each runner's `claude_code_self_hosted_runner_locked_account` [metric](/docs/en/self-hosted-environments-reference#prometheus-metrics) or the `locked_account` field of its `[runner:health]` log line to see who holds it. Both show the owner's email only after the runner has been issued a session token carrying an `act.email` claim, which a Claude Tag agent's sessions never do. Without the claim, the runner emits no `locked_account` series and logs `locked_account=yes`, which tells you the runner is locked but not to which owner. Add replicas, or wait for an existing runner to drain and restart. If the environment uses on-demand runners, check the orchestrator instead; see [On-demand runners](/docs/en/self-hosted-environments-configuration#on-demand-runners).
* **Sessions fail immediately after pickup**: open the session in claude.ai/code to see the error. If the error shows that git couldn't authenticate, check the runner's [git credentials](#configure-git). On a runner started with `--use-anthropic-git-proxy`, see [When sessions fail to start on a runner with the git proxy](#when-anthropic-doesnt-serve-a-session).

  An unwritable base directory stops the runner at startup instead of failing sessions. See the **Runner exits at startup with `cannot create or write to base directory`** entry in this list.
* **A session is picked up, but Claude never answers its first message**: if your runners reach `api.anthropic.com` through a proxy, configure it to pass the session's `/worker/events/stream` response through as it arrives. Raising the runner's timeouts doesn't help. To confirm the cause in the runner's log, see [A session is picked up, but Claude never answers its first message](#when-a-sessions-first-message-is-never-answered).
* **Sessions fail to start on a runner that set `--use-anthropic-git-proxy`**: look in the runner's log for `access denied by the git proxy`, or for a git error that names an `api.anthropic.com` address containing `/git_proxy/`. To tell whether Anthropic served the session and fix the cause, see [When sessions fail to start on a runner with the git proxy](#when-anthropic-doesnt-serve-a-session).
* **Sessions can't reach the network through an authenticating egress proxy**: when the source you set with [`--proxy-authorization-command` or `--proxy-authorization-file`](#authenticate-to-an-egress-proxy) fails, times out after 30 seconds, or yields an empty value, the runner answers that connection `502 Bad Gateway` and logs why. The runner redacts the command's stderr in that log and never logs the header value. With `--proxy-authorization-command`, run the command yourself on the host to confirm it prints the whole header value on stdout. If the runner instead exits at startup with `could not start the proxy-authorization listener`, it couldn't open its loopback listener.
* **Runner logs `Poll failed` lines containing `rejecting the malformed poll response`**: the runner received a work-poll response whose body isn't the queue's expected JSON. One cause is an intercepting proxy or a captive portal answering with its own page. If the runner connects through a proxy, configure the proxy to pass responses from `api.anthropic.com` through unaltered.

  The runner rejects the malformed response, counts it under the `transport` kind of the `claude_code_self_hosted_runner_poll_errors_total` [metric](/docs/en/self-hosted-environments-reference#prometheus-metrics), and retries on the failed-poll schedule described in [Session lifecycle](/docs/en/self-hosted-environments#session-lifecycle). The runner keeps serving its live sessions. Before v2.1.246, the runner read such a response as an empty work queue, which could end its live sessions or make it exit.
* **A session fails with `couldn't be found in the remote repository` or `couldn't find remote ref`**: look for the branch on your git host. Search for exactly the name in the message.

  The session's error includes `Retrying will fail the same way until you fix the missing branch described below.` When the error names the branch, the text under `Last output before exit:` reads:

  ```text theme={null}
  The branch '<ref>' couldn't be found in the remote repository <repo>. If it was never pushed, push it. If it was deleted after a merge, restore it from its pull request. Then send a new message, or start a new session from a branch that has been pushed. (couldn't find remote ref)
  ```

  * **The branch isn't on the host**: push it if it was never pushed, or restore it from its pull request if it was deleted after a merge.
  * **The branch exists and you don't administer the runner**: send the runner's administrator the full message and tell them the branch exists.
  * **The branch exists and the runner has a `checkout` hook**: a git command in your hook can print `couldn't find remote ref` to stderr before the hook exits non-zero. Find that command, and correct the ref it asks for or the remote it fetches from. The runner passes your hook the revision the session asked for as [`CLAUDE_RUNNER_REPO_REF`](/docs/en/self-hosted-environments-configuration#checkout).
  * **The branch exists and the runner has no `checkout` hook**: the runner fetches the branch itself. If a [`--git-host-rewrite`](#rewrite-git-urls-for-private-networks) applies to the repository, confirm that the host it rewrites to has the branch under the same name, and push the branch there if it doesn't.
  * **The branch exists and the runner is older than v2.1.301**: upgrade the runner as described in [Pin the version](#pin-the-version), so that a different failure shows its own error. Before v2.1.301, other failures with `couldn't find remote ref` in their error output were also reported as a deleted branch.

  Once the runner is upgraded or the cause is fixed, send the session a new message, or start a new session from a branch that has been pushed. If none of these checks finds the cause, [report an issue](#report-an-issue). Before v2.1.314, the message said the branch `no longer exists on the remote`. Follow the same checks for that message.

  For the source the session pushes results to, a deleted branch fails the session. For a git source the session only reads from, the runner skips that source and continues on the remaining ones. The runner fails the session when skipping would leave it with no repository at all. Before v2.1.228, such a session started in an empty directory.
* **Claude Tag sometimes doesn't post its reply in Slack**: the reply reminder is a [hook the control plane supplies](/docs/en/self-hosted-environments-configuration#how-each-session’s-config-is-assembled). Confirm the runner is Claude Code v2.1.229 or later with `claude --version`, since older runners ignore supplied hooks; confirm `python3 --version` succeeds inside the runner image, since the hooks run `python3`; and confirm no settings file turns hooks off, whether `disableAllHooks` in `managed-settings.json`, the runner user's `~/.claude/settings.json`, or the repository's `.claude/settings.json` or `.claude/settings.local.json`, or `allowManagedHooksOnly` or a [`strictPluginOnlyCustomization`](/docs/en/settings-reference#strictpluginonlycustomization) that covers hooks in managed settings.
* **A session starts without one of its repositories**: on a runner with no [`checkout` hook](/docs/en/self-hosted-environments-configuration#checkout), the git host can refuse the runner's access check for a repository the session only reads from. The runner then skips that repository, logs a `[runner:warn] could not access context source` line naming the refusal, and starts the session on the remaining ones.

  With its own git credentials, the runner can skip a repository when the host answers that the repository wasn't found, git finds no credentials for the host, or authentication fails.

  With [`--use-anthropic-git-proxy`](#use-the-anthropic-git-proxy), when the git proxy refuses a repository with `access denied by the git proxy`, the runner skips it. The log line then says `blocked by the git proxy`. For the causes to check, see the `remote: access denied by the git proxy` case in [When sessions fail to start on a runner with the git proxy](#when-anthropic-doesnt-serve-a-session).

  A network failure, a timeout, or any other HTTP `403` still fails the session start, as does a refusal for a repository the session pushes results to. The runner still fails a session that skipping would leave with no repository at all.

  The access check runs again each time the session starts on a runner, so once the runner's git identity has read access, the next start clones the repository. Before v2.1.274, each of these refusals failed the session start.
* **The log shows `could not read context source`**: this line, unlike `could not access context source`, means the git host kept answering HTTP `429`, or a wrapper you installed as `git` kept exiting `75`. The runner skipped that repository. To retry, start a new session. The runner also tries the repository again each time this session starts on a runner.

  With no `checkout` hook, the runner can skip a repository the session only reads from, unless it's first among the session's repositories. Before v2.1.311, the session start failed.
* **A session fails to start with `This runner couldn't read`**: the runner asked the git host for a repository with its [git credentials](#configure-git) and got a not-found answer. The repository doesn't exist, or those credentials can't reach the repository.
  * **If you administer the runner**: give its git credentials read access to the repository, then start a new session.
  * **If you started the session**: if the repository doesn't exist, start a new session with the right repository. If the runner can't reach the repository, ask the runner's administrator to grant access, then start a new session.
* **A session fails to start with `This runner couldn’t use a folder on its machine`**: check the `[runner:error]` lines in the runner's log. If the folder is a link to your clone, name the clone with [`--repository-folder`](#reuse-a-pre-warmed-checkout).
* **Sessions take minutes to start or resume**: one cause is a fresh clone. On a fleet that starts each runner on an empty disk, with no [`checkout` hook](/docs/en/self-hosted-environments-configuration#checkout), the runner clones the session's repositories afresh before it starts Claude Code. A session that resumes on an empty disk waits for the same clone again.

  You can skip or shorten the clone:

  * **To skip the fresh clone**: supply a [pre-warmed checkout](#reuse-a-pre-warmed-checkout).
  * **You already supply a pre-warmed checkout**: [confirm that the runner uses it](#confirm-that-the-runner-uses-your-clone).
  * **The runner clones, then exits after one session**: lower [`CLAUDE_RUNNER_FETCH_DEPTH`](/docs/en/self-hosted-environments-reference#environment-variable-only-settings) from its default of 50 commits to fetch less history.

  If you use a hook, it runs in place of the runner's clone, so look at what your hook does instead. Watch the `claude_code_self_hosted_runner_session_init_duration_seconds` [metric](/docs/en/self-hosted-environments-reference#prometheus-metrics) to see how long starts take.
* **Turns fail with a 401**: when a turn ends with a 401 or 403 from the Anthropic API, the runner fetches a fresh [`CLAUDE_CODE_OAUTH_TOKEN`](/docs/en/self-hosted-environments-configuration#wrapper-scripts) from Anthropic and passes it to the session. The failed turn isn't retried. This token is short-lived, and the runner rotates it over the session's stdin.

  When a fetch fails, the runner logs an `inference_token refresh failed` line that says when it will retry, and it keeps retrying for as long as the session runs.

  If every call starts failing about 30 minutes into a session, a wrapper script has likely severed the session's stdin, so token rotations can't reach it. To check for severed stdin, search the runner's log for `WARNING:` lines that contain `NOT delivered` or `reports that its stdin has closed`. Requires Claude Code v2.1.352 or later on the runner and in the session. See [Keep stdin and file descriptor 3 attached](/docs/en/self-hosted-environments-configuration#keep-stdin-and-file-descriptor-3-attached).

  Before v2.1.274, the runner stopped retrying a failed fetch after a few attempts and waited for the next scheduled one. A failed turn didn't trigger a fetch, so every turn failed with a 401 until the next scheduled fetch.
* **A session shows `The server has refused to renew this session's access to the model`**: the session's [`CLAUDE_CODE_OAUTH_TOKEN`](/docs/en/self-hosted-environments-configuration#wrapper-scripts) has expired, and the runner has received HTTP 400 in answer to its requests for a new token. The runner logs `the server has refused to renew the inference_token`. Turns in that session fail. The runner keeps requesting a new token for as long as the session's process runs:

  * **A request succeeds**: a session that showed the warning then shows `The server renewed this session's access to the model`
  * **Turns keep failing**: the process eventually exits, and the session shows a failure such as `The session process exited with code 1`

  To keep working without waiting for a new token, start a new session. If a new session fails too, check whether a proxy or gateway of yours gave the HTTP 400 answer. If none did, [contact your Anthropic account team](#report-an-issue) with the first session's ID.
* **A turn fails in claude.ai/code with `This model needs a newer version of Claude Code`**: the Claude Code version that your runners start sessions with is older than the session's model requires, so the API [rejects the request](/docs/en/errors#claude-code-does-not-support-this-model). Upgrade the runners to the version that the message asks for, or a later one, as described in [Pin the version](#pin-the-version). Until then, developers can pick a different model in the session.
* **Pod is killed mid-drain**: raise `terminationGracePeriodSeconds` to at least the value the runner logs at startup. See [Shutdown timing](#shutdown-timing).
* **A session fails with `Out of memory. The kernel killed`**: give the runner more memory. See [Size CPU and memory for sessions](#size-cpu-and-memory-for-sessions).
* **A session fails with `No error output reached the runner`**: if the runner's log shows `child debug log preserved at` for that session, read the file at the path on that line. If you use a wrapper script or [`command` hook](/docs/en/self-hosted-environments-configuration#command), [keep its stderr attached](/docs/en/self-hosted-environments-configuration#keep-stdin-and-file-descriptor-3-attached) so you see the error output the next time a session fails.
* **Runner logs a `[runner:log]` line ending `was paused or too slow`**: the runner kept running and needs no restart. Until the stdout or stderr stream named in the line was read again, the runner discarded all but that stream's newest 256 KiB of lines. If you passed [`--log-file`](/docs/en/self-hosted-environments-reference#runner-cli-flags), look there for the discarded lines.
* **Runner logs `Nobody can read this process's stdout anymore`**: whatever read the runner's stdout is gone, so the runner stops writing there for the rest of its run and keeps running. While stderr is still open, this line and the runner's later status lines, `[runner:fatal]` lines included, go to stderr, so read them there.

Once logging is initialized, the runner writes its lifecycle log, including `[runner:fatal]` lines, to stdout, and debug output to stderr, all as plain-text lines rather than JSON. The base directory failures described in the troubleshooting entries above print to stderr before that point. Capture both streams with `--log-file`, which also lets `self-hosted-runner doctor` tail them, or with your platform's log collection.

Each session's child process writes a separate debug log. On failure the runner surfaces the log's tail alongside the session in claude.ai/code. Unless you started the runner with [`--remove-session-state`](/docs/en/self-hosted-environments-reference#runner-cli-flags), it also keeps a failed session's log on disk and prints its path in the runner log.

### When the runner exits

Don't restart an [on-demand runner](/docs/en/self-hosted-environments-configuration#on-demand-runners), because its work order is single-use. A runner that exits right after it starts needs different handling from one that exits for any other reason.

* **A normal exit**: the runner finished its sessions and drained, reached its retire time, or was told to stop. Restart it so the environment has capacity again. [Runner lifecycle](/docs/en/self-hosted-environments#runner-lifecycle) describes these exits.
* **A failed start**: the runner can't start with the configuration or host it was given, so it exits seconds after it starts, and it exits the same way every time you restart it. Restarting it faster doesn't help. Someone needs to read its output and fix the cause.
* **Lost contact**: a runner that can't reach Anthropic for longer than its [lease](/docs/en/self-hosted-environments#session-lifecycle), for example while its host sleeps, can be removed from the environment. When a removed runner reconnects, it exits. Its log can show a `[runner:fatal]` line that contains `runner record gone server-side` or, after a longer outage, [`poll auth failed`](/docs/en/self-hosted-environments-quickstart#set-up-an-environment-and-runner). The runner doesn't register again by itself, so restart it.

Configure your supervisor to restart the runner whenever it exits, to wait longer between restarts when the runner keeps exiting right after it starts, and to tell someone when that keeps happening.

For production, have your supervisor restart the runner on a fresh disk, in a new container or VM, as [Harden your deployment](#harden-your-deployment) recommends.

#### Recognize a failed start

When the runner can't start, it prints a line that says why, and then it exits. For most causes the line contains `[runner:fatal]`. For some causes the line begins with `error:` instead, including when the runner can't parse its flags, can't read the environment secret, or can't create or write to the base directory. The next line then points to `--help`.

Most log lines start with a timestamp and `[self-hosted-runner]`, which the sample below leaves out. For example, a runner started with the Anthropic git proxy and a capacity above one prints a line like this one:

```text theme={null}
[runner:fatal] --use-anthropic-git-proxy requires --capacity 1 (the proxy URL is per-session and linked worktrees share origin). Omit --use-anthropic-git-proxy or set --capacity 1.
```

Look for the line in the runner's standard output and standard error, in your platform's container logs, or in the file you set with [`--log-file`](/docs/en/self-hosted-environments-reference#runner-cli-flags). The runner prints an `error:` line before it opens the log file, so look for it in the terminal or your container logs, as [Troubleshooting](#troubleshooting) notes.

These also help when you read a failed start:

* **No line at all**: a runner that the host kills prints neither. If the output ends with no `[runner:fatal]` line and no `error:` line, check whether the host or your orchestrator stopped the process, for example for exceeding a memory limit.
* **The exit code**: the runner doesn't set aside an exit code for errors that repeat on every start. It exits with the same code for a configuration error, such as an unsupported combination of flags, and for a failure that can clear by itself, such as the API staying unreachable through the runner's own retries. Base the decision to wait longer on how soon the runner exited, and read the runner's output to learn why.
* **An environment that looks healthy**: some startup steps run after the runner registers with your environment, such as [`--configure-git`](#let-the-runner-configure-git) and the Anthropic git proxy's credential setup. If one of those steps fails, the environment can go on listing that runner for a few minutes after the process has exited, and the **Cloud environments** page can read **Healthy** while no runner is picking up work. If sessions stay queued in an environment that looks healthy, check whether your supervisor is restarting the runner.

#### Restart with a wait that grows

When a runner keeps exiting right after it starts, have your supervisor wait longer before each restart:

* **Kubernetes**: the kubelet does this by default for the [Deployment](#kubernetes) on this page, and the wait grows on each restart up to a ceiling.

  A runner that drains often can show the `CrashLoopBackOff` status, so read the output before you conclude that the runner can't start.

  This command reads the last run's output from one pod of the Deployment:

  ```bash theme={null}
  kubectl logs --previous -n claude-runners deploy/claude-runner
  ```

  When the last run was a failed start, the `[runner:fatal]` or `error:` line is among the last lines of the output. To read another pod's last run, name that pod in place of `deploy/claude-runner`.
* **Docker and Docker Compose**: with `restart: always`, as in the [Compose recipe](#docker-compose) on this page, Docker waits longer before each restart of a container that keeps exiting, up to a ceiling.

  Replace `<container>` with the container's name in the command below, which reads how many times Docker has restarted the container:

  ```bash theme={null}
  docker inspect --format '{{.RestartCount}}' <container>
  ```

  A number that keeps climbing means Docker keeps restarting the runner.
* **A systemd unit**: with `Restart=always`, systemd by default waits the same `RestartSec` before every restart, whether after a failed start or a normal exit. Choose a value that suits both, and alert on the unit's restart count.

  If the unit reaches its start rate limit, five starts in 10 seconds by default, systemd stops restarting it. Start it again once the rate limit's interval has passed or after you run `systemctl reset-failed`.
* **A shell loop or your own supervisor**: start with a wait of five seconds. After each run that ended within a minute, double the wait for the next restart, up to five minutes. After a run that lasted a minute or more, go back to five seconds.

#### Check why the runner keeps exiting

When the runner has exited right after starting several times in a row, stop and check these before restarting it again.

* **The last `[runner:fatal]` or `error:` line**: it says why the runner stopped. [Troubleshooting](#troubleshooting) lists the common causes.
* **What the service's environment can reach**: if the runner starts by hand and fails under your supervisor, compare the user, the home directory, the `PATH`, and the memory limit. `--configure-git` and the Anthropic git proxy need git on the `PATH` and a writable `~/.gitconfig`.
* **The environment secret**: if you revoked the secret or mistyped it, the runner prints a line that contains `RegisterRunner auth failed`.
* **The environment's Activity tab**: open the environment on the [**Cloud environments** page](https://claude.ai/admin-settings/cloud-environments), select **Activity**, then select the **Runners** view. If new runners keep appearing there and none picks up work, your supervisor is restarting the runner.

For guided diagnosis on the runner host, run the [doctor subcommand](#troubleshooting).

### A session is picked up, but Claude never answers its first message

If a runner picks up a session but Claude never answers the first message, and your runners reach `api.anthropic.com` through a proxy, the proxy may be the cause. Anthropic sends a session its messages over one streaming response that stays open. If your proxy buffers it, or ends it before passing anything on, the first message never arrives. Other requests from the session still succeed.

To fix it, change how the proxy handles this request:

```text theme={null}
GET https://api.anthropic.com/v1/code/sessions/<session-id>/worker/events/stream
```

* **Don't buffer the response**: pass it through as it arrives. Its content type is `text/event-stream`.
* **Let the response stay open**: it can stay open for up to an hour. If the proxy has an idle timeout, keep it well above 15 seconds, because Anthropic sends a keep-alive at least that often by default.

Then start a new session and check that Claude answers. Raising the runner's timeouts doesn't help: you only wait longer before the runner stops the session.

#### Confirm the cause in the runner's log

These steps are for runners on Claude Code v2.1.287 or later, at the default `--log-level info`. Older runners log these lines later, or not at all.

1. Wait for [`--startup-timeout-min`](/docs/en/self-hosted-environments-reference#runner-cli-flags) to pass, 15 minutes by default. The runner then stops the session and logs a line that contains `no child output for` and ends `— releasing`.
2. Search the runner's log for `SDKStartup: SSE`. These lines follow a `finished: interrupted` line, a few lines after the one in step 1. Most have no timestamp, so a log collector may show them elsewhere.
3. Find the line in this table:

| Log line contains | What to do |
| :- | :- |
| `SSE connect failed (no response in 30s)` or `SSE liveness timeout` | Check that the proxy forwards the request, passes the response's headers and data through as they arrive, and doesn't drop the connection |
| `SSE connect failed (HTTP` and a status code | Check the proxy's own log. If the proxy answered the request itself, let the request through it. |
| `SSE connect failed (` and any other text | The text in the parentheses is the error. Look for the same connection in the proxy's own log. |
| `SSE stream ended by server`, again and again | Check the proxy's time limit for long-lived responses. A single such line is normal. |
| `SSE reconnected after` | Look for one of the other lines after it. This one doesn't mean that anything reached the session. |

If the log has none of these lines, or the proxy's log shows nothing wrong, [report an issue](#report-an-issue).

#### Stop the session from trying again

The session keeps the message pending, and a runner that can serve the session's owner picks the session up again. Until you change the proxy, the session waits the same way each time. To stop that, archive the session in claude.ai/code.

### Check whether auto mode's server-side review reaches your sessions

To see whether [server-side classifier review](/docs/en/permission-modes#server-side-classifier-review) reaches the sessions on your runners, run a test session and read the runner's log. Requires Claude Code v2.1.341 or later on the runner and in the session.

Without the review, a session in auto mode can stop to ask for approval, have actions denied, or fall back to classifier requests that [some accounts are billed for](/docs/en/auto-mode-classifier-billing).

**1. Start a test runner**

Start one runner yourself as the only runner in a [test environment](/docs/en/self-hosted-environments-quickstart#set-up-an-environment-and-runner). Set it up like the runners in your fleet.

**2. Start a session in auto mode**

At claude.ai/code, start a session in that test environment and select **Auto** in the mode dropdown.

**3. Run a command that writes a file**

Ask Claude to run a shell command that writes a file, such as `touch /tmp/auto-mode-check`.

**4. Search the runner's log**

Search the runner's stdout or [`--log-file`](/docs/en/self-hosted-environments-reference#runner-cli-flags) file for `auto mode server check`. To find your session's lines, take the ID from the session's claude.ai/code URL and replace its `session_` prefix with `cse_`.

If each matching line for the session ends in `on`, as this example does, the session reports that the review reached it:

```text theme={null}
[runner:session] <session-id> auto mode server check, as the session reports it: on
```

If Anthropic hasn't turned the review on for your [Claude Tag](https://claude.com/docs/claude-tag/overview) sessions, they can go without it and show `off reason=anthropic` or `off reason=set_by_server`.

The wording of the `auto mode server check` line can change in any release.

#### If the `auto mode server check` line says `off`

A line that ends `off reason=<reason>` means that at least one model request in the session went without the review.

When the fix is to remove a variable, remove it on the test runner first. Then restart that runner and test again in a new session.

This table lists what to do for each reason:

| Reason | What to do |
| :- | :- |
| `network_or_provider` | Have your proxy or gateway [pass the review request and results through](/docs/en/auto-mode-classifier-billing#make-the-session-eligible). With no proxy or gateway in the path, [report an issue](#report-an-issue) to confirm whether your provider and region have the review. |
| `variable_off` | If you turned off [`CLAUDE_CODE_AUTO_MODE_SERVER`](/docs/en/env-vars) because of a proxy or gateway, first have the proxy or gateway [pass the review through](/docs/en/auto-mode-classifier-billing#make-the-session-eligible). Then remove the variable where it's set, such as your [wrapper script](/docs/en/self-hosted-environments-configuration#wrapper-scripts), the runner's environment variables, or the [`env` setting](/docs/en/settings-reference#env). |
| `betas_off` | Once your proxy or gateway accepts beta features, remove [`CLAUDE_CODE_DISABLE_EXPERIMENTAL_BETAS`](/docs/en/llm-gateway-protocol#disable-pre-release-capabilities) where it's set. If the variable isn't set, [report an issue](#report-an-issue). |
| `anthropic`, `set_by_server`, `rules_too_large`, or any other reason | If Anthropic hasn't turned the review on for your Claude Tag sessions and one shows `anthropic` or `set_by_server`, leave your setup as it is. Otherwise, test again later, and report an issue with the session's ID if the reason repeats. |

#### If the runner's log has no `auto mode server check` line

If the runner's log has no `auto mode server check` line for the session, the test is inconclusive. To find the cause, check the session, your proxy or gateway, your wrapper script, and the runner's warnings:

1. Confirm that the session ran the command in auto mode on Claude Code v2.1.341 or later.

2. If the turn failed before the command ran, check whether your proxy or gateway rejects model requests that ask for the review. If it does, have it [pass the review request and results through](/docs/en/auto-mode-classifier-billing#make-the-session-eligible). A rejection can fail the turn without a warning in the runner's log.

3. Confirm that any wrapper script [keeps file descriptor 3 attached](/docs/en/self-hosted-environments-configuration#keep-stdin-and-file-descriptor-3-attached).

4. Search the log since the runner last started for these `[runner:warn]` lines, and follow the advice they print:

   * **`auto mode's server-side safety check`**: a model request that asked for the review failed or came back without it
   * **`Claude Code started without`**: your wrapper script or [`command` hook](/docs/en/self-hosted-environments-configuration#command) dropped a variable or file descriptor that the runner passes, or started an older Claude Code. This line can appear under an earlier session's ID.

5. If none of these checks finds the cause, [report an issue](#report-an-issue) and include the session's ID.

## What's next

* [Customize sessions](/docs/en/self-hosted-environments-configuration): wrapper scripts, lifecycle hooks, on-demand runners, MCP servers, and permissions
* [Test end to end](/docs/en/self-hosted-environments-testing): verify a new runner image from CI before promoting it
* [Reference](/docs/en/self-hosted-environments-reference): every CLI flag, environment variable, and metric