# Self-hosted environments quickstart
Source: https://code.claude.com/docs/en/self-hosted-environments-quickstart

Set up your first self-hosted environment: install Claude Code, create the environment, start a runner, and route a session to it.

> [!NOTE]
>
> Self-hosted environments are in public beta on Team and Enterprise plans; [Availability and limitations](/docs/en/self-hosted-environments#availability-and-limitations) covers the enablement path. This page gets your first session running; see [Self-hosted environments](/docs/en/self-hosted-environments) for what they are and [Deploy to production](/docs/en/self-hosted-environments-deploy) for hardening and fleet recipes.

A [self-hosted environment](/docs/en/self-hosted-environments) runs Claude Code [cloud sessions](/docs/en/claude-code-on-the-web) on infrastructure your organization operates, executed by runner processes you deploy. This quickstart stands up your first one, the smallest that works: one runner on a single host, running one test session. There are two steps: [create the environment, start a runner, and route a session to it](#set-up-an-environment-and-runner), then [message that session from your terminal](#send-a-follow-up-message-to-a-running-session). You'll move between two surfaces: claude.ai for creating the environment, checking its status, and routing a session, and a terminal on the host for everything the runner does.

By the end you'll have an environment on the [**Cloud environments** admin page](https://claude.ai/admin-settings/cloud-environments), a runner polling for work, and a session running on your host. Before you connect real repositories or internal systems, work through [Deploy to production](/docs/en/self-hosted-environments-deploy), which covers the security posture, egress control, git credentials, and orchestration.

## Prerequisites

### Organization and roles

The claude.ai side needs:

* **Allow self-hosted environments** turned on by an [Owner](/docs/en/cloud-environments#organization-shared-environments) on the [**Cloud environments** admin page](https://claude.ai/admin-settings/cloud-environments); the **New** button doesn't appear until it is. If you don't hold the role, someone who does can create the environment and hand you its secret; the runner and terminal steps on this page need no claude.ai role, and where a step checks status in the admin UI, the runner's own log lines give you the same signal.
* The [GitHub connector](https://claude.ai/admin-settings/connectors) turned on by an Owner, and each developer's own [GitHub connection](/docs/en/web-quickstart#connect-github), so they can pick github.com repositories when they start sessions.

### Host and network

The runner host needs:

* A Linux or macOS host or container with outbound HTTPS to `api.anthropic.com`, to `claude.ai` and the download hosts it redirects to for the install step below, and to your git host for the clone; the [network requirements table](/docs/en/self-hosted-environments-deploy#network-requirements) has the full list. Windows isn't supported as a runner host; run the runner in a Linux container instead. Developer workstations aren't affected, since sessions start from claude.ai in a browser.
* A repository for the test session: a public one, or one this host can already clone by its HTTPS URL without being asked for credentials. An SSH key alone isn't enough, because the runner clones the repository's `https://` URL. To clone over SSH instead, see [Rewrite git URLs for private networks](/docs/en/self-hosted-environments-deploy#rewrite-git-urls-for-private-networks).
* A clock synchronized to real time, for example with NTP.

### Software on the runner host

Install on the host before you start:

* **Claude Code v2.1.224 or later**, with any of the [standard install methods](/docs/en/setup). The runner is part of the standard `claude` binary, and earlier versions don't recognize the `self-hosted-runner` subcommand. A runner that serves Claude Tag sessions needs v2.1.229 or later and `python3` on its `PATH`, since the [hooks the control plane supplies](/docs/en/self-hosted-environments-configuration#how-each-session’s-config-is-assembled) for those sessions run `python3`.

  To pin the exact version your fleet runs, see [Pin the version](/docs/en/self-hosted-environments-deploy#pin-the-version). For container images, see the Dockerfile in [Deploy to production](/docs/en/self-hosted-environments-deploy#build-the-runner-image).
* **Git 2.24 or newer**. Some git options on the deploy page need newer versions; [Configure git](/docs/en/self-hosted-environments-deploy#configure-git) states each floor.

Confirm the host is ready:

```bash theme={null}
claude self-hosted-runner --help
```

A ready host prints the runner's usage text, listing flags such as `--environment-secret-file`. On versions older than 2.1.224, the command prints the general `claude --help` output instead. If you see that output, [update Claude Code](/docs/en/setup#update-claude-code). If you run `claude` from a container image, [rebuild the image](/docs/en/self-hosted-environments-deploy#build-the-runner-image) with version 2.1.224 or later.

## Set up an environment and runner

Use either the [guided setup](#run-the-guided-setup) or the [manual steps](#set-up-manually). The guided setup is a single command that starts an interactive Claude Code session and walks you through the rest. Use the manual steps instead on a host where an interactive session isn't possible. Also use them when someone who holds the Owner role created the environment and handed you its secret, since the guided setup needs an Owner sign-in.

### Run the guided setup

The guided setup walks you through creating the environment in the admin UI, starts a local runner, confirms that the runner registers, and writes a cheat sheet to `./runner-setup/CHEAT-SHEET.md`. Before you run it, confirm your sign-in and version:

* **Sign-in**: run it on a machine where you've signed in with `claude auth login` using an account that holds an Owner role. With only an API key or a third-party model provider, the session starts but its organization checks fail.
* **Version**: confirm the [version check](#software-on-the-runner-host) passed. On versions older than 2.1.224, the setup command starts a Claude session with the words as the prompt instead of the guided setup.

To start the guided setup, run the setup subcommand in your shell and follow the prompts:

```bash theme={null}
claude self-hosted-runner setup
```

The setup's last step can stop the runner it started. If you leave the setup before that step, the runner keeps running. If the runner has stopped when the setup ends, accept the setup's offer to start it again. The offer requires Claude Code v2.1.341 or later. On earlier versions, follow `./runner-setup/CHEAT-SHEET.md` to start the runner. Once the runner is running, [route a session to the environment](#route-a-session).

### Set up manually

Create the environment on claude.ai, start the runner from a terminal on the host, then return to claude.ai to confirm the runner appears and route a session to it. If someone who holds the Owner role already created the environment and handed you its secret, start at step 2.

**1. Create an environment**

Go to the [**Cloud environments** page](https://claude.ai/admin-settings/cloud-environments) in admin settings. Under **Self-hosted environments**, select **New**, name the environment, and select **Create**.

On the wizard's second step, select **Copy environment key** to copy the environment secret, which the admin UI labels an environment key. claude.ai shows the secret once, and it expires 365 days after creation. If you lose it, [replace the secret](#replace-the-environment-secret).

**2. Start a runner**

Create the secret directory. This command and the next use `/etc/claude`, which needs root, and the secret file they create is readable only by the user who runs them. If the runner will run as another user, it exits with `error: Failed to read environment secret file <path> (EACCES: permission denied, open '<path>')`. In that case, run both commands as the runner's user with a directory that user can write to in place of `/etc/claude`, and pass the same path to `--environment-secret-file`. Any path the runner process can read works.

```bash theme={null}
mkdir -p /etc/claude
```

Write the environment secret to a file. The command below reads from your terminal so the secret stays out of shell history: paste the value you copied, press Enter, then Ctrl-D, and the subshell's `umask` makes the file readable only by its owner.

```bash theme={null}
(umask 077 && cat > /etc/claude/environment-secret)
```

Choose a base directory, replacing `<writable-dir>` in the runner command below with an absolute path that the runner can write to or create. The runner creates the directory at startup, then checks repositories out and creates per-session directories under it. Without `--base-dir` it uses `/workspace`, which only works if that directory already exists and is writable or you start the runner as root.

> [!WARNING]
>
> Use a directory dedicated to the runner, not your home directory or a directory of your own clones. The runner treats whatever it finds at `<writable-dir>/<repo-owner>/<repo>` as its own clone, and can reset it and overwrite or delete files in it.

If the runner can't create or write to the base directory, it exits at startup with an error naming the directory instead of registering. See [Troubleshooting](/docs/en/self-hosted-environments-deploy#troubleshooting).

To have the runner take only your own sessions, start it with the email address you use at claude.ai:

```bash theme={null}
claude self-hosted-runner --environment-secret-file '/etc/claude/environment-secret' --base-dir '<writable-dir>' --lock-to-account '<your-email>'
```

Without `--lock-to-account`, the runner can take sessions that other people start, and run them with your access to this machine. To serve those sessions, first [harden your deployment](/docs/en/self-hosted-environments-deploy#harden-your-deployment).

The runner logs `Registered: runner_id=<runner-id>` once it has registered with your environment, then begins polling for work. Started with this command, it exits after serving one session, not after each turn. To serve more sessions, start the runner again each time it exits. See [If the runner exits](#if-the-runner-exits) for when that happens and what the runner logs.

**3. Verify the runner appears**

Return to the [**Cloud environments** page](https://claude.ai/admin-settings/cloud-environments). Your environment's status changes from **No runners deployed** to **Healthy** within a few seconds of the runner starting. To see the runner itself, open the environment's **Activity** tab and select the **Runners** view. If you don't have access to the admin page, the `Registered: runner_id=<runner-id>` line in the runner's log from the previous step gives you the same signal.

**4. Route a session to the environment**

Start a session at claude.ai/code and select your environment from the environment picker, where self-hosted environments appear alongside Anthropic-hosted ones. For the repository, pick the one from the [prerequisites](#host-and-network): a public repository, or one this host can already clone by its HTTPS URL without being asked for credentials.

The next available runner picks up the queued session and logs `Picked up session <session-id>` along with its active count and capacity, so you can confirm from the runner's own output which host took the session. Watch the session work and read Claude's replies at [claude.ai/code](https://claude.ai/code).

If the session doesn't start working, match what you see:

* **The session sits queued**: see [Troubleshooting](/docs/en/self-hosted-environments-deploy#troubleshooting).
* **The session fails to start with a git error**: if the error includes git's `could not read Username for` followed by your git host's URL, the runner had no HTTPS credentials for that host.
  * **Supply HTTPS credentials**: see [Configure git](/docs/en/self-hosted-environments-deploy#configure-git)
  * **Clone over SSH instead**: if the runner host already has an SSH key, see [Rewrite git URLs for private networks](/docs/en/self-hosted-environments-deploy#rewrite-git-urls-for-private-networks)
  * **After either fix**: start the runner again and watch the failed session instead of starting a new one. If it has failed several times, wait several minutes for the runner to log `Picked up session`.
  * **To use a different repository instead**: [archive](/docs/en/claude-code-on-the-web#archive-sessions) or [delete](/docs/en/claude-code-on-the-web#delete-sessions) the failed session, then start the runner again and start a new session. Otherwise, the runner can pick up the failed session instead of the new one.

### Replace the environment secret

Replace the environment secret if you suspect it leaked, after you lose it, or to rotate it:

* **The secret may have leaked**: follow [the deploy page's steps for a suspected compromise](/docs/en/self-hosted-environments-deploy#after-a-suspected-compromise).
* **You lost the secret or plan to rotate it**: have an [Owner](/docs/en/cloud-environments#organization-shared-environments) go to the [**Cloud environments** page](https://claude.ai/admin-settings/cloud-environments), open the environment's **Configuration** tab, and select **Issue new key**. Roll the new secret out to your runners, then have the Owner revoke the old one on the same tab.

After the old secret is revoked, runners that started with it fail their next authenticated poll and exit, logging `poll auth failed`. Start them again with the new secret, or let your orchestrator restart them.

### If the runner exits

If the runner exits during this quickstart, start it again. The runner can exit on its own:

* **Nothing left running**: the log shows `[runner:exit] account workload drained — exiting`. The runner [exits by design](/docs/en/self-hosted-environments#runner-lifecycle) once it's no longer running any session, for example:
  * **You archived or deleted the session**: start the runner again
  * **The session failed to start**: [fix the cause](#session-doesnt-start), then start the runner again
* **Lost contact**: the log shows a `[runner:fatal]` line with `runner record gone server-side` or with `poll auth failed`. If the runner loses contact with Anthropic for a while, for example because the host sleeps, it can exit when it next reaches Anthropic.

After the first turn the session is still attached and the runner is still up, so you can [send the session a follow-up message](#send-a-follow-up-message-to-a-running-session) without restarting the runner first.

For production, deploy the runner under an orchestrator that restarts it on exit and waits longer between restarts when the runner keeps exiting right after it starts. See [Deploy to production](/docs/en/self-hosted-environments-deploy) and [When the runner exits](/docs/en/self-hosted-environments-deploy#when-the-runner-exits).

## Send a follow-up message to a running session

Once a session is running on your environment, send it a follow-up from the `claude` CLI on any machine where you're logged in with `claude auth login`; the command doesn't need to run from the machine that started the session. The command posts one message:

```bash theme={null}
claude -p "your message" --cloud <session-id>
```

For `<session-id>`, pass the bare `session_...` or `cse_...` ID or the session's claude.ai/code URL. A successful send prints `Sent to cloud session.` with the session ID and a view link. Accepted ID forms, JSON output, and the account and policy requirements are on [Send follow-ups from the CLI](/docs/en/claude-code-on-the-web#send-follow-ups-from-the-cli), since the command works the same against Anthropic-hosted sessions.

## What's next

* [Deploy to production](/docs/en/self-hosted-environments-deploy): harden the deployment, control egress, configure git credentials, and run the fleet under Kubernetes or Compose
* [Customize sessions](/docs/en/self-hosted-environments-configuration): wrapper scripts, lifecycle hooks, on-demand runners, MCP servers, and permissions
* [Test end to end](/docs/en/self-hosted-environments-testing): a CI smoke test that dispatches a session and reads Claude's replies