# Self-hosted environments reference
Source: https://code.claude.com/docs/en/self-hosted-environments-reference

Reference for the self-hosted runner and orchestrator: CLI flags, environment variables, and Prometheus metrics.

> [!NOTE]
>
> Self-hosted environments are in public beta on Team and Enterprise plans; an [Owner](/docs/en/cloud-environments#organization-shared-environments) enables them by turning on **Allow self-hosted environments** on the [**Cloud environments** admin page](https://claude.ai/admin-settings/cloud-environments). This page is the flag and metric reference; see the [quickstart](/docs/en/self-hosted-environments-quickstart) for setup and [Deploy to production](/docs/en/self-hosted-environments-deploy) for the fleet recipes.

This page is the reference for the two processes you run in a [self-hosted environment](/docs/en/self-hosted-environments): the runner, which executes Claude Code [cloud sessions](/docs/en/claude-code-on-the-web) on your hosts, and the optional autoscaling orchestrator, which starts runners as sessions queue. Each has its own flag table. Both run on Linux or macOS hosts, which the defaults such as `/workspace` and `~/.claude` assume. Run `claude self-hosted-runner --help` for the authoritative list on your installed version.

Metric series and a few API fields still use `pool` for what these pages call an environment. The environment ID is the `pool_id` field, with the form `ccpool_...`: wherever these pages show a `pool` identifier, it names the environment. CLI flags and environment variables spell it `environment`, such as `--environment-secret-file`; the deprecated `pool` spellings still work, as the [`--environment-secret-file` row](#runner-cli-flags) describes.

## Runner CLI flags

Most flags have a corresponding environment variable. When both are set, the flag takes precedence. Duration flags take minutes or seconds on the CLI, but the paired environment variable is always in milliseconds, indicated by the `_MS` suffix, and the Default column shows the flag's unit: `--exit-if-unused-min 10` is equivalent to `SELF_HOSTED_RUNNER_IDLE_SHUTDOWN_MS=600000`, and a Helm value like `SELF_HOSTED_RUNNER_STARTUP_TIMEOUT_MS: "15"` means 15 milliseconds, not the 15-minute default.

| Flag | Env var | Default | Description |
| :- | :- | :- | :- |
| `--agent-proxy-url <url>` | `SELF_HOSTED_RUNNER_AGENT_PROXY_URL` | unset | The `https://` URL of a [self-hosted Agent Proxy](/docs/en/self-hosted-agent-proxy), with no user name or password. Can't be combined with `--proxy-authorization-command` or `--proxy-authorization-file`. See [Point runners at the Agent Proxy](/docs/en/self-hosted-agent-proxy-setup#point-runners-at-the-agent-proxy). |
| `--api-url <url>` | none | `https://api.anthropic.com` | API base URL. Override only for testing. |
| `--base-dir <path>` | `SELF_HOSTED_RUNNER_BASE_DIR` | `/workspace`; none on Windows | Directory for repository checkouts and per-session working directories. The runner needs write access to this path or its parent. The runner creates the directory at startup and exits with `cannot create or write to base directory` when it can't create or write to it. Before v2.1.225, the runner created the directory when the first session started, so an unusable path failed sessions rather than startup. On Windows, which isn't a supported runner host, there is no default: the runner exits at startup unless you pass the flag or set the variable. Use the same value on every runner in an environment. See [Keep the base directory and capacity identical across runners](/docs/en/self-hosted-environments-deploy#keep-the-base-directory-and-capacity-identical-across-runners). |
| `--capacity <n>` | none | `1` | Maximum concurrent sessions this runner handles. All sessions belong to the same locked [owner](/docs/en/self-hosted-environments#key-concepts). Use the same value on every runner in an environment; see [Keep the base directory and capacity identical across runners](/docs/en/self-hosted-environments-deploy#keep-the-base-directory-and-capacity-identical-across-runners). |
| `--client-label <label>` | `SELF_HOSTED_RUNNER_CLIENT_LABEL` | the host's hostname | Label the runner sends when it registers. The runner also reports it as the `client_label` label of [`claude_code_self_hosted_runner_info`](#prometheus-metrics). Requires Claude Code v2.1.248 or later. |
| `--configure-git` | `SELF_HOSTED_RUNNER_CONFIGURE_GIT=1` | off | At startup, write global git identity, enable Anthropic commit signing, turn on git push negotiation, and install commit hooks that append a `Co-authored-by:` trailer. Push negotiation requires Claude Code v2.1.257 or later. See [Configure git](/docs/en/self-hosted-environments-deploy#configure-git). |
| `--confine-repo-settings <mode>` | `SELF_HOSTED_RUNNER_CONFINE_REPO_SETTINGS` | `warn` | Sets the mode of the guard that flags a session when a repository's committed settings try to grant write or read access outside that session's own workspace, set environment variables, or override the operator's sandbox or hooks posture, such as `sandbox.enabled: false` or `disableAllHooks`. The default `warn` logs the violation and still starts the session, `enforce` refuses the session, and `off` disables the scan. See [Harden your deployment](/docs/en/self-hosted-environments-deploy#harden-your-deployment). |
| `--debug-token-dir <path>` | `SELF_HOSTED_RUNNER_DEBUG_TOKEN_DIR` | unset | Write live tokens to disk for inspection. Debug only; don't use in production. |
| `--defer-shutdown-max-min <n>` | `SELF_HOSTED_RUNNER_DEFER_SHUTDOWN_MAX_MS` | `0` | On the first `SIGTERM` or `SIGINT`, keep serving the sessions already attached instead of draining them, then release whatever is still attached N minutes later and exit. Raise your host's stop timeout before you set this. See [Defer the drain past the first signal](/docs/en/self-hosted-environments-deploy#defer-the-drain-past-the-first-signal). `0` disables. Requires Claude Code v2.1.238 or later. |
| `--drain-grace-sec <n>` | `SELF_HOSTED_RUNNER_DRAIN_GRACE_MS` | `0` | Until the runner receives a shutdown signal or reaches its retire time, controls when the runner exits after its active sessions finish: `0` exits immediately without polling for more, and a positive value keeps the runner alive and re-polling the locked owner's queue for that many seconds first, at the cost of the per-session container isolation described in the [hardening section](/docs/en/self-hosted-environments-deploy#harden-your-deployment). After a first signal you deferred with [`--defer-shutdown-max-min`](/docs/en/self-hosted-environments-deploy#defer-the-drain-past-the-first-signal), the runner exits as soon as it holds no sessions, whatever you set here. |
| `--drain-marker-file <path>` | `SELF_HOSTED_RUNNER_DRAIN_MARKER_FILE` | unset | Marker file that your host writes to announce a graceful drain before sending `SIGTERM`. When the file exists as the drain starts, the runner reports its exit to Anthropic as a host drain rather than a plain shutdown signal. The drain itself, including the `--drain-wait-sec` hold, runs the same as without the flag. Name a path on a local filesystem that sessions can't write to. Requires Claude Code v2.1.271 or later. |
| `--drain-wait-sec <n>` | `SELF_HOSTED_RUNNER_DRAIN_WAIT_MS` | `0` | Once the drain starts, which is on `SIGTERM` unless you set [`--defer-shutdown-max-min`](/docs/en/self-hosted-environments-deploy#defer-the-drain-past-the-first-signal), wait up to N seconds for each session's in-flight turn and background tasks to finish before terminating the child. During this wait, the runner counts a background task that has just finished as still running until the follow-up turn that reads its result starts, for at most the [`SELF_HOSTED_RUNNER_BG_RESULT_GRACE_MS`](#environment-variable-only-settings) window. [Raise your stop timeout too](/docs/en/self-hosted-environments-deploy#let-running-turns-finish-before-a-restart). |
| `--environment-secret-file <path>` | `SELF_HOSTED_RUNNER_ENVIRONMENT_SECRET` | required | Path to a file containing the environment secret, or, for runners spawned by the [orchestrator](/docs/en/self-hosted-environments-configuration#on-demand-runners), the single-use work-order JWT. `SELF_HOSTED_RUNNER_ENVIRONMENT_SECRET` carries the secret value directly, not a file path. The older `--pool-secret-file` flag and `SELF_HOSTED_RUNNER_POOL_SECRET` variable still work and print a deprecation notice to stderr; preview-program runner builds older than 2.1.216 only recognize those older names. |
| `--exec-path <path>` | `SELF_HOSTED_RUNNER_EXEC_PATH` | own binary | Binary or wrapper script to spawn for each session. See [Wrapper scripts](/docs/en/self-hosted-environments-configuration#wrapper-scripts). |
| `--exit-if-unused-min <n>` | `SELF_HOSTED_RUNNER_IDLE_SHUTDOWN_MS` | `0` | Exit after N minutes of polling with no work ever assigned, for autoscaler scale-down. `0` disables. |
| `--git-host-rewrite <from>=<to>` | none | unset | Rewrite `https://<from>/...` source URLs to `https://<to>/...` before cloning, for split-horizon DNS. Repeatable; flag only. |
| `--git-ssh-rewrite <host>` | none | unset | Rewrite `https://<host>/...` source URLs to `git@<host>:...` before cloning, for SSH-only git hosts. Repeatable; flag only. For Bitbucket Cloud, see [Rewrite git URLs for private networks](/docs/en/self-hosted-environments-deploy#rewrite-git-urls-for-private-networks). |
| `--health-host 127.0.0.1` | none | every network interface | Serve `/healthz` and `/metrics` on `127.0.0.1` only. Requires Claude Code v2.1.341 or later. |
| `--health-port <port>` | `SELF_HOSTED_RUNNER_HEALTH_PORT` | `8080` | Port for the `/healthz` and `/metrics` listener. Set `0` to disable. |
| `--hold-idle-file <path>` | `SELF_HOSTED_RUNNER_HOLD_IDLE_FILE` | unset | File your host keeps changing to hold an idle session on the runner. See [Keep an idle session while its processes run](/docs/en/self-hosted-environments-deploy#keep-an-idle-session-while-its-processes-run). Requires Claude Code v2.1.311 or later. |
| `--hooks-dir <path>` | `SELF_HOSTED_RUNNER_HOOKS_DIR` | unset | Directory of lifecycle hook scripts. See [Lifecycle hooks](/docs/en/self-hosted-environments-configuration#lifecycle-hooks). |
| `--host-config-snapshot <mode>` | `SELF_HOSTED_RUNNER_HOST_CONFIG_SNAPSHOT` | `disk` | Where the runner keeps the startup snapshot of the [host config directory](#environment-variable-only-settings) that it seeds each session from. `disk` copies the snapshot into a runner-owned directory under `--base-dir` and, at each session start, verifies every file against an in-memory digest. If a file in the copy has been modified, the session fails and the runner refuses sessions until you restart it. `memory` holds the whole snapshot on the heap, capped at 64 MiB; over the cap, sessions start without host config and show a notice saying so. When the runner can't write the disk snapshot, it logs the failure and uses `memory` for that run. Requires Claude Code v2.1.271 or later. |
| `--kill-session-after-min <n>` | `SELF_HOSTED_RUNNER_MAX_LIFETIME_MS` | `0` | Limit a session to N minutes wall-clock, as a safety limit for stuck sessions. On v2.1.260 or later, the runner releases a session that reaches the limit so it can resume on its user's next message, and terminates it only if it's still on the runner when the [`SELF_HOSTED_RUNNER_MAX_LIFETIME_GRACE_MS`](#environment-variable-only-settings) grace window ends. Before v2.1.260, the runner terminated the session at the limit. See [Some sessions don't count as idle](/docs/en/self-hosted-environments-deploy#some-sessions-don’t-count-as-idle) for the details and how to choose a value. `0` disables. |
| `--lock-to-account <id>` | `SELF_HOSTED_RUNNER_LOCK_TO_ACCOUNT` | unset | Pre-lock the runner to a specific account at startup instead of locking on first session. Accepts an email address or `user_...` ID in the environment's organization. A pre-locked runner never picks up Claude Tag channel sessions, which have no account. |
| `--log-file <path>` | `SELF_HOSTED_RUNNER_LOG_FILE` | unset | Mirror runner logs to a file in addition to stdout and stderr, created with `0600` permissions. Required for `self-hosted-runner doctor` to tail logs locally. |
| `--log-level <level>` | none | `info` | `info` or `debug` |
| `--max-hold-min <n>` | `SELF_HOSTED_RUNNER_MAX_HOLD_MS` | `1440` | With `--hold-idle-file`, release a held session anyway N minutes after it went idle. A value at or below `--release-idle-session-min` holds nothing. `0` turns the hold off. Requires Claude Code v2.1.311 or later. |
| `--nested-model-access [bool]` | `SELF_HOSTED_RUNNER_NESTED_MODEL_ACCESS` | off | Let commands in a session run `claude -p` and call the model as the session's owner. The calls can bill usage credits without asking, and they stay out of the session's record. To keep people's access apart, run their sessions as separate Unix users. When the runner doesn't open access for a session, it logs `nested model access NOT OPENED` with the reason. Requires Claude Code v2.1.327 or later. |
| `--nested-model-allow <models>` | `SELF_HOSTED_RUNNER_NESTED_MODEL_ALLOW` | unset | Comma-separated model IDs that `--nested-model-access` forwards calls to. The runner checks each call's model against this list, not the host's `availableModels` setting. An ID ending in `*` matches a prefix. Repeatable, and required with `--nested-model-access`. |
| `--nested-model-call-budget <n>` | `SELF_HOSTED_RUNNER_NESTED_MODEL_CALL_BUDGET` | `200` | Maximum model calls per session through `--nested-model-access`. The limit counts calls and doesn't cap spend. The count restarts with the runner, and when the session moves to another runner. |
| `--no-agent-proxy-session-tokens` | `SELF_HOSTED_RUNNER_NO_AGENT_PROXY_SESSION_TOKENS=1` | off | [Register directly](/docs/en/self-hosted-agent-proxy-deploy#register-a-runner-directly-with-anthropic), so the runner and its sessions hold tokens that also work without the self-hosted Agent Proxy. |
| `--post-session-hook-timeout-sec <n>` | `SELF_HOSTED_RUNNER_POST_SESSION_HOOK_TIMEOUT_MS` | `60` | Budget for the [`post-session` hook](/docs/en/self-hosted-environments-configuration#post-session) on every session end, including runner shutdown |
| `--proxy-authorization-command <command>` | `SELF_HOSTED_RUNNER_PROXY_AUTHORIZATION_COMMAND` | unset | Shell command the runner runs for every connection to your egress proxy, using its trimmed stdout as the `Proxy-Authorization` header value. Requires `HTTPS_PROXY` or `HTTP_PROXY`, and can't be combined with `--proxy-authorization-file`. See [Authenticate to an egress proxy](/docs/en/self-hosted-environments-deploy#authenticate-to-an-egress-proxy). Requires Claude Code v2.1.238 or later. |
| `--proxy-authorization-file <path>` | `SELF_HOSTED_RUNNER_PROXY_AUTHORIZATION_FILE` | unset | File the runner reads for every connection to your egress proxy, using its trimmed contents as the `Proxy-Authorization` header value. Use this flag for a token another process rotates in place. Carries the same requirements as `--proxy-authorization-command`, and can't be combined with it. See [Authenticate to an egress proxy](/docs/en/self-hosted-environments-deploy#authenticate-to-an-egress-proxy). Requires Claude Code v2.1.238 or later. |
| `--push-outcome-on-release` | `SELF_HOSTED_RUNNER_PUSH_OUTCOME_ON_RELEASE` | off | On a runner-initiated session end such as a drain or idle release, the runner pushes primary session branches with new commits to `origin` before deleting the workspace. Best-effort; adds 30 seconds to the shutdown budget. Requires git 2.29 or later to resume from them. Restrict push access to `claude/*` refs; see [Resumed sessions lose unpushed work](/docs/en/self-hosted-environments-deploy#resumed-sessions-lose-unpushed-work). A `checkout` hook's repositories aren't pushed; snapshot those from the [`post-session` hook](/docs/en/self-hosted-environments-configuration#post-session). |
| `--release-idle-session-min <n>` | `SELF_HOSTED_RUNNER_SESSION_IDLE_MS` | `0` | Release a session slot after N minutes of inactivity once a turn finishes or the session waits for the user's action. [Some sessions don't count as idle](/docs/en/self-hosted-environments-deploy#some-sessions-don’t-count-as-idle), so pair with `--kill-session-after-min`. A finished background task keeps the session busy for at most the [`SELF_HOSTED_RUNNER_BG_RESULT_GRACE_MS`](#environment-variable-only-settings) window. To delay a release, set [`--hold-idle-file`](/docs/en/self-hosted-environments-deploy#keep-an-idle-session-while-its-processes-run). `0` disables. |
| `--remove-session-state [bool]` | `SELF_HOSTED_RUNNER_REMOVE_SESSION_STATE` | off | Remove a session's per-session directories under `<base-dir>/_sessions/` when the session ends on this runner, whatever the outcome. [Reuse a pre-warmed checkout](/docs/en/self-hosted-environments-deploy#reuse-a-pre-warmed-checkout) describes what they hold and who can read them when they stay. The removal is best-effort: the per-session directories stay in place when the runner is killed or reaches its drain deadline before cleanup runs. With the flag on, a failed or interrupted session's debug log isn't kept on disk. Requires Claude Code v2.1.268 or later. |
| `--repository-folder <owner>/<repo>=<folder>` | `SELF_HOSTED_RUNNER_REPOSITORY_FOLDER` | unset | At `--capacity 1`, use `<folder>` as the clone of a repository that no `checkout` hook prepares. Repeatable; comma-separated in the variable. See [Reuse a pre-warmed checkout](/docs/en/self-hosted-environments-deploy#reuse-a-pre-warmed-checkout). Requires Claude Code v2.1.328 or later. |
| `--retire-at <epoch-seconds>` | `SELF_HOSTED_RUNNER_RETIRE_AT` | unset | Retire the runner at an absolute Unix timestamp in seconds, for infrastructure that kills the runner at a known time; [Runner lifecycle](/docs/en/self-hosted-environments#runner-lifecycle) describes the release sequence and how to size the margin. Values before 2001 or after the year 5138 are rejected by the flag and ignored by the environment variable. |
| `--server-auto-mode-lists <mode>` | `SELF_HOSTED_RUNNER_SERVER_AUTO_MODE_LISTS` | `no-allow` | Which of the [auto mode](/docs/en/permission-modes#eliminate-prompts-with-auto-mode) classifier rule lists that the control plane sends with a session may reach that session: `all`, `no-allow`, or `none`. See [Auto mode rule lists](#auto-mode-rule-lists) for what each value applies. An invalid value stops the runner at startup. Requires Claude Code v2.1.295 or later. |
| `--session-stop-grace-sec <n>` | `SELF_HOSTED_RUNNER_SESSION_STOP_GRACE_MS` | `5` | How long to wait for the Claude process to exit cleanly after a session ends, before force-killing it. Raise the value if the child's own `SessionEnd` hooks need more time. |
| `--start-dir <owner>/<repo>=<folder>` | `SELF_HOSTED_RUNNER_START_DIR` | unset | Have Claude start work in `<folder>` when `<owner>/<repo>` is the session's first repository, as in `acme/web=services/api`. Settings, hooks, and MCP servers [load as they do without the flag](/docs/en/self-hosted-environments-configuration#repository-settings-in-sessions-with-several-repositories). Repeatable; comma-separated in the variable. Requires Claude Code v2.1.330 or later. |
| `--startup-timeout-min <n>` | `SELF_HOSTED_RUNNER_STARTUP_TIMEOUT_MS` | `15` | How long to wait on a child process that hasn't initialized before releasing the session's slot. See [Session startup timeout](#session-startup-timeout) for where the count starts and which sessions it leaves running. `0` disables the timeout. On v2.1.337 or later, if the `--release-idle-session-min` limit comes first, the runner can apply it to a resumed session that loads with nothing to run. |
| `--trust-workspace [bool]` | `SELF_HOSTED_RUNNER_TRUST_WORKSPACE` | on | Honor a repository's `permissions.allow` and `additionalDirectories`. Set `false` to ignore both, its hooks, `model`, and access-granting `sandbox.*` keys, such as `sandbox.network.allowedDomains`. Then put settings that sessions need in the [host config directory](#environment-variable-only-settings)'s `settings.json`, with absolute paths in `additionalDirectories`. A wrapper script or runner [`command` hook](/docs/en/self-hosted-environments-configuration#command) must pass on `CLAUDE_CODE_IGNORE_PERSISTED_TRUST`, or it can undo `false`. Ignoring hooks requires v2.1.319 or later. Ignoring `model` and those keys requires v2.1.339 or later. |
| `--use-anthropic-git-proxy` | `CLAUDE_RUNNER_USE_GIT_PROXY=1` | off | Clone repositories on github.com via the [Anthropic git proxy](/docs/en/self-hosted-environments-deploy#use-the-anthropic-git-proxy) instead of customer-managed git auth. Requires `--capacity 1` and git 2.32 or later; the runner refuses to start otherwise. Also requires Claude Code v2.1.267 or later. Supersedes the rewrite flags. |

Most duration flags have a maximum, chosen to keep each timeout inside the runtime's 32-bit timer ceiling of roughly 24.85 days. The `--*-min` flags cap at 10080 minutes, 7 days; `--drain-grace-sec` at 604800 seconds, also 7 days; and `--drain-wait-sec` at 86400 seconds, 24 hours. `--session-stop-grace-sec` and `--post-session-hook-timeout-sec` are uncapped. Overrunning a cap behaves differently per surface:

* **Flag**: startup fails with an error.
* **Environment variable**: the runner clamps the value to the timer ceiling rather than rejecting it.

### Session startup timeout

If a session lost its slot during a turn such as `/code-review`, update the runner and the child binary to v2.1.309 or later. From v2.1.299 through v2.1.308, the runner released a session, even mid-turn, once the startup timeout passed without a `user` or `assistant` message.

With `--startup-timeout-min <n>`, the runner releases a session's slot when its child hasn't initialized within `<n>` minutes after cloning. During a turn that begins before the child initializes, the session keeps its slot until `<n>` minutes pass with no line on the child's [activity channel](/docs/en/self-hosted-environments-configuration#keep-stdin-and-file-descriptor-3-attached). Once the child initializes, the runner clears that count and `--release-idle-session-min` governs release. To limit a session whose child is alive but stuck, set `--kill-session-after-min`.

### Auto mode rule lists

`--server-auto-mode-lists` lets you decide which [auto mode](/docs/en/permission-modes#eliminate-prompts-with-auto-mode) classifier rules from outside the runner reach the sessions on your runners. Anthropic's control plane can send rule lists with a session and ask the runner to apply them. Some entries may be rules an admin of your organization wrote. The lists are `environment`, `soft_deny`, and `allow`:

* **`environment`**: an entry can make the classifier allow more as well as less.
* **`soft_deny`**: an entry blocks an action unless the user explicitly asked for it or an `allow` exception applies.
* **`allow`**: the exceptions to `soft_deny` entries.

The flag's value picks which lists the runner applies:

* **`no-allow`**: the default. Applies `environment` and `soft_deny` and withholds `allow`. An `environment` entry can still make the classifier allow more, so the default doesn't rule out every loosening.
* **`all`**: applies all three lists.
* **`none`**: applies none of them. Pick `none` to rule out every loosening from these lists. It also drops the `soft_deny` restrictions.

No runner setting makes the control plane ask the runner to apply the lists. When it doesn't ask, sessions receive no list whatever you set. To see which happened, start the runner with `--log-level debug`. For each session the runner then logs a line containing `the server asked this runner to apply`, or one containing `the server did not ask this runner to apply the auto mode lists it sends`.

## Orchestrator CLI flags

The `self-hosted-runner orchestrator` subcommand, which spawns [on-demand runners](/docs/en/self-hosted-environments-configuration#on-demand-runners), accepts `--api-url`, `--environment-secret-file`, `--hooks-dir`, `--health-port`, and `--log-level` with the same defaults as the runner and, where the runner's flag has one, the same environment variable, except that `--hooks-dir` is required and must contain a `spawn-runner` hook. It also takes its own flags:

| Flag | Default | Description |
| :- | :- | :- |
| `--agent-proxy-url <url>` | unset | Self-hosted Agent Proxy URL for the runners that your `spawn-runner` hook starts. Takes precedence over `SELF_HOSTED_RUNNER_AGENT_PROXY_URL` in the orchestrator's environment. The orchestrator exits at start on an unusable URL. Your hook receives the URL in that variable and must set it on each runner it starts. |
| `--hook-concurrency <n>` | `4` | Maximum `spawn-runner` hooks running in parallel. Also caps how many spawn requests are claimed per poll. |
| `--hook-timeout <sec>` | `60` | Terminate the hook's process tree after this many seconds. The timeout plus its 5-second kill grace must stay below `--expected-spawn-seconds`; the orchestrator enforces this at startup. |
| `--hook-label <label>=<values>` | unset | Pass a session's [`--metadata`](/docs/en/cli-reference#cli-flags) label to the hook as `CLAUDE_RUNNER_META_<LABEL>`. List allowed values as `size=small,large` or `cpus=1..64`. A spawn request with another value [blocks the session from spawning](/docs/en/self-hosted-environments-configuration#the-spawn-runner-hook). Fixed-fleet runners ignore labels and can take the session. Repeat per label, identically on every replica. Requires `--min-idle 0` and Claude Code v2.1.328 or later. |
| `--expected-spawn-seconds <sec>` | `120` | Expected p99 time from when the orchestrator receives a spawn request to when the runner registers, including any wait for capacity on your platform. The server enforces a range of 10 to 3600. Sent on every poll as the server-side lease: if no runner registers before it elapses, the session is re-offered with a fresh order ID. All replicas must share this value. |
| `--min-idle <n>` | `0` | Keep at least N idle session slots free by spawning standby runners proactively. `0` disables pre-warming. Pair with the runner's `--exit-if-unused-min` so surplus standby runners reclaim themselves. |
| `--no-agent-proxy-session-tokens` | off | Have the runners that your hook starts [register directly](/docs/en/self-hosted-agent-proxy-deploy#register-a-runner-directly-with-anthropic). Your hook receives the setting as `SELF_HOSTED_RUNNER_NO_AGENT_PROXY_SESSION_TOKENS` and must set it on each runner it starts. |
| `--shutdown-drain-sec <n>` | `0` | On `SIGTERM`, stop polling for spawn requests and give running `spawn-runner` hooks and any unanswered poll up to this many seconds to finish before stopping what's left. At `0`, stop running hooks immediately. Maximum `3600`, which the orchestrator enforces at startup. To choose a value, see [Size `--shutdown-drain-sec` and the orchestrator's stop timeout](/docs/en/self-hosted-environments-configuration#size-shutdown-drain-sec-and-the-supervisors-stop-timeout-for-the-orchestrator). Requires Claude Code v2.1.299 or later. |
| `--health-host 127.0.0.1` | every network interface | Serve [`/healthz`](#health-endpoint) and `/metrics` on `127.0.0.1` only, so clients that connect over the network fail. The orchestrator exits at startup on any other value. Before you set the flag, see [Serve orchestrator health endpoints on loopback only](/docs/en/self-hosted-environments-configuration#serve-orchestrator-health-endpoints-on-loopback-only). Requires Claude Code v2.1.334 or later. |
| `--debug-dir <path>` | unset | Write debug files for each spawn request to disk. Debug only; don't set in production. |

### SCM connector flags

The SCM connector isn't available, so leave the flags in this section unset. If you set `--scm-connector-host`, the connection doesn't open, and the orchestrator keeps retrying it. Runners still start as sessions queue.

The connector is a standing WebSocket connection from the orchestrator to Anthropic's control plane. It's designed to let hosted pre-session flows, such as the repository picker and the branch or ref resolver, reach a GitHub Enterprise Server host that's only routable from inside your network. See [Network requirements](/docs/en/github-enterprise-server#network-requirements) on the GitHub Enterprise Server page for what those flows need.

| Flag | Default | Description |
| :- | :- | :- |
| `--scm-connector-host <host[:port]>` | unset | GitHub Enterprise Server hostname to forward requests to. Port defaults to `443`. |
| `--scm-connector-id <n>` | required with `--scm-connector-host` | The numeric ID of your organization's GitHub Enterprise Server connection. |
| `--scm-connector-provider <slug>` | `ghe` | Path segment identifying the provider, matching `^[a-z0-9-]{1,32}$`. |
| `--scm-connector-ca-file <path>` | unset | Extra CA bundle, in PEM format, for TLS connections to the GitHub Enterprise Server host. |
| `--scm-connector-host-rewrite <from>=<to_host:to_port>` | unset | For end-to-end testing only: redirects the TCP connection while keeping the Host header and TLS SNI as `--scm-connector-host`. |

On each connection attempt the orchestrator sends its existing environment secret, and it retries automatically with exponential backoff, capped at 30 seconds plus jitter.

## Environment-variable-only settings

These runner settings are read from the environment only and cover behavior most deployments leave at the default:

| Env var | Default | Description |
| :- | :- | :- |
| `SELF_HOSTED_RUNNER_BG_RESULT_GRACE_MS` | `30000` | How long the runner considers a session busy after a background task finishes while the follow-up turn that reads the result hasn't started. The [`--drain-wait-sec` and `--release-idle-session-min` rows](#runner-cli-flags) describe where the hold applies on drain and idle release, and [Runner lifecycle](/docs/en/self-hosted-environments#runner-lifecycle) describes where it applies on `--retire-at` retirement. `0` or an unusable value falls back to the default, so the hold can't be turned off. Requires Claude Code v2.1.228 or later. |
| `SELF_HOSTED_RUNNER_HOST_CONFIG_DIR` | `~/.claude` | Directory captured into the runner's startup snapshot and seeded into each session's `CLAUDE_CONFIG_DIR`; changes on disk apply after a runner restart. Setting the variable also moves where the runner reads `.claude.json` for [MCP seeding](/docs/en/self-hosted-environments-configuration#mcp-servers), so setting it, including to its own default, relocates that lookup; point at an empty directory to disable seeding entirely. |
| `SELF_HOSTED_RUNNER_MAX_LIFETIME_GRACE_MS` | `900000` | How long the runner waits after a session reaches its `--kill-session-after-min` limit, for a running turn to finish or the release to complete, before it terminates the session |
| `SELF_HOSTED_RUNNER_POST_TURN_SETTLE_MS` | `7000` | Cap on how long the runner counts a session as busy for the `--drain-wait-sec` drain after a turn finishes, while the session's process reports the turn's end to Anthropic. `0` or an unusable value falls back to the default, so the hold can't be turned off. Requires Claude Code v2.1.275 or later. |
| `SELF_HOSTED_RUNNER_SKIP_AGENT_PROXY_CHECK` | unset | When `1`, the runner starts sessions without checking that it can reach the [self-hosted Agent Proxy](/docs/en/self-hosted-agent-proxy). The runner also [registers directly](/docs/en/self-hosted-agent-proxy-deploy#register-a-runner-directly-with-anthropic), so it needs direct access to the Anthropic API. Set the variable only when your [`--exec-path`](#runner-cli-flags) program gives sessions a route to the proxy, or trust in its listener certificate, that the runner lacks. Sessions still need the proxy, as do HTTPS clones without `--use-anthropic-git-proxy`. |
| `SELF_HOSTED_RUNNER_SIGKILL_GRACE_MS` | `30000` | How long the runner waits for the OS to deliver `SIGKILL` to a child stuck in uninterruptible I/O before exiting itself. Floored at `--post-session-hook-timeout-sec` plus 15 seconds, and 30 more when `--push-outcome-on-release` is set, so the effective minimum is 75 seconds at defaults. |
| `CLAUDE_RUNNER_DISABLE_RENEWAL_WARNING` | unset | When `1`, the runner doesn't post `The server has refused to renew this session's access to the model` in a session. After each refusal, it waits until the next scheduled renewal to ask again. Requires Claude Code v2.1.319 or later. |
| `CLAUDE_RUNNER_FETCH_DEPTH` | `50` | Git fetch depth for fresh clones. Set a positive integer, or `full` or `0` for a complete fetch. For a clone that's already in the workspace, see [Reuse a pre-warmed checkout](/docs/en/self-hosted-environments-deploy#reuse-a-pre-warmed-checkout). |
| `CLAUDE_RUNNER_FETCH_SERVER_PROGRESS_CAP_MS` | `600000` | How long in milliseconds, per attempt, a git fetch may wait for its first data while the git server's own progress numbers keep rising, as when the server prepares the pack for a large repository. `0` or `off` turns the wait off: such a fetch is then cut off after two minutes without data. Any other whole number is clamped to between `120000` and `1800000`, 2 to 30 minutes. Requires Claude Code v2.1.295 or later. |
| `CLAUDE_RUNNER_SKIP_GIT_VERIFY` | unset | When `1`, skip the `.git` presence check after a `checkout` hook runs. Set this when your hook materializes a non-git source. |
| `FORCE_AUTOUPDATE_PLUGINS` | unset | When `1`, let plugin marketplaces auto-update even though the binary is pinned |
| `CLAUDE_CODE_DISABLE_BOOT_IDLE_REPORT` | unset | When `1`, the runner uses the `--startup-timeout-min` limit instead of a shorter `--release-idle-session-min` limit to release a resumed session with nothing to run. The `ready_idle_sessions` [metric](#prometheus-metrics) stays at `0`. Requires Claude Code v2.1.337 or later. |
| `CLAUDE_CODE_DISABLE_ARTIFACT` | unset | When `1`, disable the Artifact tool in sessions regardless of the organization's admin setting, and drop the `*.frame.claudeusercontent.com` egress requirement |

## Telemetry

Session children send operational telemetry to Anthropic unless you turn it off. For what telemetry contains, see [Telemetry services](/docs/en/data-usage#telemetry-services). Set telemetry variables on the runner process; the runner re-asserts them after applying server-provided environment variables, so the operator's setting takes precedence over the server's.

One control is specific to self-hosted environments: `CLAUDE_CODE_BYOC_ENABLE_DATADOG=1` opts in to Datadog operational metrics, which are off by default in self-hosted environments. The general Claude Code telemetry controls, `DISABLE_TELEMETRY`, `DO_NOT_TRACK`, `DISABLE_ERROR_REPORTING`, and `CLAUDE_CODE_DISABLE_NONESSENTIAL_TRAFFIC`, apply to session children as documented in the [environment variable reference](/docs/en/env-vars). [`CLAUDE_CODE_DISABLE_FEATURE_FLAGS`](/docs/en/env-vars#variables) is related but different: setting `CLAUDE_CODE_DISABLE_FEATURE_FLAGS=1` disables feature-flag fetching, and telemetry stays on unless `DISABLE_TELEMETRY` is also set. `CLAUDE_CODE_DISABLE_FEATURE_FLAGS` requires Claude Code v2.1.319 or later.

`CLAUDE_CODE_ENABLE_TELEMETRY` is unrelated: it enables OpenTelemetry export to your own collector, as described in [Monitoring](/docs/en/monitoring-usage), and doesn't control Anthropic's analytics.

## Health endpoint

The runner serves `GET /healthz` on the configured health port once it has registered and finished its startup checks. From then on, the response is `200 OK` whenever the process is alive, whatever state the poll loop is in, so an HTTP probe on this endpoint detects a dead process only. The JSON body describes current state:

```json theme={null}
{
  "status": "ok",
  "runner_id": "ccrunner_...",
  "active_sessions": 2,
  "connected": true,
  "last_error": null,
  "last_poll_at": "2026-03-31T18:04:11.220Z",
  "last_poll_age_ms": 842
}
```

To see why the last poll failed, read the `last_error` field. One failed poll sets the `connected` field to `false` and the next successful one to `true`, so don't restart a runner on a single `false`. Anyone who can reach the health port can read `last_error`, which can show host names and a proxy's or the server's words. Both fields require Claude Code v2.1.347 or later.

Alert on `last_poll_age_ms`, but don't use it in a liveness probe; keep that probe on the HTTP status code. The value is the time since the last successful poll, so it also rises while the runner can't reach Anthropic. Both `last_poll_at` and `last_poll_age_ms` are `null` until the first poll succeeds. To catch polls that fail from the start, also alert on `claude_code_self_hosted_runner_poll_errors_total`, listed under [Prometheus metrics](#prometheus-metrics).

### Orchestrator health endpoint

The orchestrator's `/healthz`, on its health port, returns `200` whenever the process is alive. The body includes these top-level fields:

* `connected`: whether the most recent poll succeeded. To catch failing polls, gate readiness and alerting on this field.
* `last_error`: the reason when `connected` is `false`.
* `queue_counts`: spawn request counts by state.

> [!TIP]
>
> For an HTTP readiness probe, use the orchestrator's `GET /readyz` endpoint. The endpoint returns `200` when the most recent poll succeeded and `503` otherwise. Requires Claude Code v2.1.341 or later.

When the [SCM connector](#scm-connector-flags) is configured, the orchestrator's `/healthz` body also carries `scm_connector_connected` and a `scm_connector` object with `connected`, `last_connected_at`, `last_error`, `reconnects`, and `requests_forwarded`. Both fields are `null` when `--scm-connector-host` isn't set.

## Prometheus metrics

Each runner serves Prometheus metrics at `GET /metrics` on the same port as `/healthz`. Key series:

| Series | Notes |
| :- | :- |
| `claude_code_self_hosted_runner_info{runner_id,version,client_label}` | Always `1`; useful for fleet inventory and version-drift detection |
| `claude_code_self_hosted_runner_capacity` | Configured `--capacity` |
| `claude_code_self_hosted_runner_memory_available_bytes` | Approximate memory left before the kernel kills processes, on Linux. When it falls below 10% of `claude_code_self_hosted_runner_memory_limit_bytes`, the memory limit of the runner's container or machine, the runner logs `memory is running out`. Lower `--capacity` or add memory. Requires Claude Code v2.1.347 or later. |
| `claude_code_self_hosted_runner_active_sessions` | Sessions currently running |
| `claude_code_self_hosted_runner_locked_account{email}` | Present once the runner has locked to a user and a session token carrying an `act.email` claim has been issued. The series is absent on a runner locked to a Claude Tag agent, whose session tokens carry no `act.email`. The label value is the account email; if your metrics store is broadly readable, drop or hash the label at scrape time, for example with Prometheus `metric_relabel_configs`. |
| `claude_code_self_hosted_runner_environment_secret_expiration_timestamp_seconds` | Unix time when the runner's environment secret expires. Create a new secret on the environment's **Configuration** tab before then, because no runner can register with an expired one. Absent on a runner started with a [work order](/docs/en/self-hosted-environments-configuration#on-demand-runners). Requires v2.1.346 or later. |
| `claude_code_self_hosted_runner_last_poll_age_seconds` | Seconds since the last successful poll. Alert if over 60. |
| `claude_code_self_hosted_runner_poll_errors_total{error_kind}` | Cumulative PollWork failures by kind: `transport`, `timeout`, `5xx`, `429`, or `4xx`. All five series are present from process start; alert on `rate(...[5m]) > 0`. |
| `claude_code_self_hosted_runner_turn_api_errors_total{error_kind}` | Turns that ended on an API error, by kind, such as `claude_code_version_too_old`, `tls_untrusted_ca`, `429`, or `5xx`. Requires Claude Code v2.1.341 or later. |
| `claude_code_self_hosted_runner_sessions_started_total{client_platform}` | Session child processes spawned over the runner's lifetime, one series per session origin such as `web_claude_ai`, `ios`, `android`, `desktop_app`, or `claude_code_cli`, or `unknown` when the server didn't send one. Slack sessions carry either `claude_in_slack` or `claude-in-slack` depending on which Slack integration created them, so match both with a regex selector such as `{client_platform=~"claude[-_]in[-_]slack"}`. Use `sum()` for the fleet total. |
| `claude_code_self_hosted_runner_sessions_completed_total{client_platform}` | Sessions that ended cleanly, labeled the same way. Broader than a plain clean exit: see [session lifecycle counter semantics](#session-lifecycle-counter-semantics) for what counts. |
| `claude_code_self_hosted_runner_sessions_failed_total{client_platform}` | Sessions that ended in failure, labeled the same way. Same caveat: see [session lifecycle counter semantics](#session-lifecycle-counter-semantics). |
| `claude_code_self_hosted_runner_sessions_interrupted_total{client_platform}` | Sessions the runner terminated for an operational reason rather than a session outcome, labeled the same way. See [session lifecycle counter semantics](#session-lifecycle-counter-semantics). |
| `claude_code_self_hosted_runner_order_to_registered_seconds` | On an [on-demand runner](/docs/en/self-hosted-environments-configuration#on-demand-runners), seconds from Anthropic issuing the work order to accepting the runner's registration. Requires Claude Code v2.1.330 or later. |
| `claude_code_self_hosted_runner_order_to_first_session_seconds` | On an on-demand runner, seconds from Anthropic issuing the work order to assigning the runner its first session. Absent on a standby runner that `--min-idle` starts. Requires Claude Code v2.1.330 or later. |
| `claude_code_self_hosted_runner_initializing_sessions` | Sessions currently in the init phase, from assignment until the child's init event |
| `claude_code_self_hosted_runner_ready_idle_sessions` | Sessions in the `initializing_sessions` count that have loaded with nothing to run, such as a paused session a user opens without sending a message. Requires v2.1.337 or later on the runner and child. |
| `claude_code_self_hosted_runner_session_queue_wait_seconds` | Histogram of seconds each session waited in the environment's queue before a poll assigned it to the runner. Use for queue-time alerting without an [orchestrator](/docs/en/self-hosted-environments-configuration#on-demand-runners). Sessions still waiting aren't sampled. Requires v2.1.346 or later. |
| `claude_code_self_hosted_runner_session_init_duration_seconds` | Histogram of session init durations |
| `claude_code_self_hosted_runner_session_init_step_duration_seconds{step}` | Histogram of session init durations by step: `connect`, `prepare`, `sources`, `branches`, or `launch`. Requires Claude Code v2.1.345 or later. |
| `claude_code_self_hosted_runner_checkout_hook_duration_seconds{result}` | Histogram of [`checkout` hook](/docs/en/self-hosted-environments-configuration#checkout) durations by result: `ok`, `failed`, or `timeout`. Requires Claude Code v2.1.345 or later. |
| `claude_code_self_hosted_runner_session_init_errors_total` | Sessions that failed before reaching init: a checkout hook failure, git prep, token issue, or a pre-init child crash |
| `claude_code_self_hosted_runner_session_start_hook_errors_total` | `SessionStart` hooks that reported an error outcome, one per failing hook execution |
| `claude_code_self_hosted_runner_hook_no_verdict_total{tier,reason,call_refused}` | `PreToolUse` hook runs that failed without deciding a tool call, by a `reason` label such as `timed_out`. The `tier` label is `managed` for hooks from [managed settings](/docs/en/managed-settings), and the `call_refused` label is `true` when the failure blocked the call. Requires v2.1.345 or later on the runner and child. |
| `claude_code_self_hosted_runner_session_idle_seconds{session_id,client_platform}` | Per-session gauge of seconds since the session went idle. Useful for terminating sessions stuck on an unanswered permission prompt. |
| `claude_code_self_hosted_runner_release_calls_total{outcome}` | The runner's calls to [release a session](#runner-cli-flags), by outcome: `released`, `declined`, or `failed`. Requires Claude Code v2.1.341 or later. |
| `claude_code_self_hosted_runner_session_release_refused_seconds{session_id,client_platform}` | For a session waiting at a permission prompt, seconds since the runner's first declined or failed call to release the session. Requires Claude Code v2.1.341 or later. |

The orchestrator serves its own series at `GET /metrics` on the same port as its `/healthz`:

| Series | Notes |
| :- | :- |
| `claude_code_self_hosted_orchestrator_info{version,pool_id,orchestrator_uuid,hostname}` | Always `1` |
| `claude_code_self_hosted_orchestrator_environment_secret_expiration_timestamp_seconds` | Unix time when the orchestrator's environment secret expires. Before then, put a new secret in its [`--environment-secret-file`](#runner-cli-flags), or Anthropic refuses its polls and it exits. Requires v2.1.346 or later. On v2.1.347 or later, it takes the new secret without a restart and logs `holds a new environment secret`. Restart an earlier version, or an orchestrator that reads the secret from a variable or a Kubernetes `subPath` mount. |
| `claude_code_self_hosted_orchestrator_connected` | `1` when the most recent poll succeeded; drops to `0` after any failed poll, whatever the failure kind |
| `claude_code_self_hosted_orchestrator_last_poll_age_seconds` | Seconds since the last poll attempt, success or failure, unlike the runner's identically-named metric, which measures since the last success; pair with `connected` to catch failing polls. The orchestrator's poll loop waits on hook execution, so alert above `--hook-timeout` plus a margin, around 90 seconds at defaults, rather than a flat 60. |
| `claude_code_self_hosted_orchestrator_poll_errors_total{error_kind}` | Cumulative PollSpawnHints failures by kind: `transport`, `timeout`, `5xx`, `429`, or `4xx`. All five series are present from process start; alert on `rate(...[5m]) > 0`. |
| `claude_code_self_hosted_orchestrator_queue_pending_sessions` | Spawn requests claimable right now |
| `claude_code_self_hosted_orchestrator_queue_backing_off_sessions` | Spawn requests in retry backoff after a retryable hook failure |
| `claude_code_self_hosted_orchestrator_queue_circuit_broken_sessions` | Sessions blocked from spawning. Each stays blocked until a user sends it a new message or an Owner retries it from the environment's **Activity** tab. The count can stay above zero after you fix the cause. Alert if above zero. |
| `claude_code_self_hosted_orchestrator_sessions_given_up_total{cause}` | Times Anthropic gave up starting a runner for a session, by cause: `lease_expiry`, `retries_exhausted`, or `hook_declined`. Use `SUM` across instances. Requires Claude Code v2.1.328 or later. |
| `claude_code_self_hosted_orchestrator_pool_pending_sessions` | Total sessions waiting on a runner for this environment. Environment-wide aggregate, identical on every orchestrator instance: use `MAX` rather than `SUM` across instances. |
| `claude_code_self_hosted_orchestrator_pool_active_sessions` | Sessions currently assigned to an alive runner in this environment. Environment-wide aggregate, identical on every orchestrator instance: use `MAX` rather than `SUM` across instances. |
| `claude_code_self_hosted_orchestrator_spawn_hooks_total{result}` | Cumulative `spawn-runner` hook outcomes: `ok`, `retryable`, `non_retryable`. Counts orchestrator hook invocations, not session children the runners spawn: not comparable to `sessions_started_total`, since capacity above one, warm pools, and runners spawned again for the same session all diverge the two. |
| `claude_code_self_hosted_orchestrator_spawn_hook_failures_total{cause}` | `spawn-runner` hook failures by cause: `exit_code`, `timeout`, `signal`, `exec_error`, `session_refused`, or `setup_error`. Requires Claude Code v2.1.341 or later. |
| `claude_code_self_hosted_orchestrator_spawn_hook_duration_seconds` | Histogram of hook durations |
| `claude_code_self_hosted_orchestrator_spawn_hook_slots`, `claude_code_self_hosted_orchestrator_spawn_hook_slots_busy` | Total and busy `spawn-runner` hook slots. The `--hook-concurrency` flag sets the total. When every slot is busy, the orchestrator waits for a free slot before it polls for sessions. Requires Claude Code v2.1.348 or later. |
| `claude_code_self_hosted_orchestrator_nack_errors_total{error_kind}` | Spawn failures the orchestrator couldn't report to Anthropic, by why the report failed: `transport`, `timeout`, `5xx`, `429`, or `4xx`. Requires Claude Code v2.1.348 or later. |
| `claude_code_self_hosted_orchestrator_warm_hints_dispatched_total` | Standby spawn requests dispatched since process start |
| `claude_code_self_hosted_orchestrator_session_queue_wait_seconds` | Histogram of seconds each session waited in the queue before the orchestrator claimed it for spawn, recorded from the queue-wait timestamp the control plane sends with each session's spawn request. Use for p50/p99 queue-time alerting. Pre-warming spawns aren't sampled. |
| `claude_code_self_hosted_orchestrator_session_queue_wait_by_reason_seconds{reason}` | Histogram of queue waits by [spawn reason](/docs/en/self-hosted-environments-configuration#find-out-why-a-spawn-request-was-sent), such as `resumed`. Requires Claude Code v2.1.328 or later. |
| `claude_code_self_hosted_orchestrator_clock_skew_seconds` | Local-minus-server clock skew; diagnostic, present once measured |
| `claude_code_self_hosted_orchestrator_scm_connector_connected` | `1` when the [SCM connector](#scm-connector-flags)'s WebSocket is open; `0` while dialing or backing off. Absent when `--scm-connector-host` isn't set. |
| `claude_code_self_hosted_orchestrator_scm_connector_requests_forwarded_total` | Cumulative HTTP requests proxied to the configured SCM host since process start. Absent when `--scm-connector-host` isn't set. |

For autoscaling, pick the series that matches your scaling style and gate it before it feeds the scaler:

* **Queue-depth scaling**: feed `claude_code_self_hosted_orchestrator_pool_pending_sessions` into your HPA or KEDA scaler, not `queue_pending_sessions`.
* **Capacity scaling**: scale on the ratio of the runner's `active_sessions` to `capacity`.
* **Gate on `connected`**: filter the query with `claude_code_self_hosted_orchestrator_connected == 1` per instance, so a disconnected replica's stale value doesn't feed the scaler.

During a full poll outage, every replica disconnected, the gated query returns no data. HPA holds the current replica count on a missing metric, but KEDA's Prometheus scaler at its default `ignoreNullValues: "true"` reads the empty result as zero and scales in; set `ignoreNullValues: "false"` on the ScaledObject, optionally with a `fallback` replica floor.

The following Prometheus Operator `PodMonitor` covers both processes. It selects pods by the `app.kubernetes.io/part-of: claude-code-self-hosted-runner` label and the named `health` port that the [Kubernetes recipe](/docs/en/self-hosted-environments-deploy#kubernetes) sets; adjust the namespaces to match your deployment:

```yaml theme={null}
# Example Prometheus Operator PodMonitor for the Claude Code self-hosted
# runner + orchestrator. Adjust the namespace and label selectors to match
# your deployment. Both the runner and the orchestrator serve /metrics on
# their --health-port (default 8080).
apiVersion: monitoring.coreos.com/v1
kind: PodMonitor
metadata:
  name: claude-code-self-hosted-runner
  namespace: monitoring
spec:
  namespaceSelector:
    matchNames:
      - claude-runners
  selector:
    matchExpressions:
      # Matches the runner Deployment from the Kubernetes recipe, plus any
      # on-demand runner Jobs and orchestrator pods you label the same way
      # and give a named 'health' containerPort.
      - key: app.kubernetes.io/part-of
        operator: In
        values: [claude-code-self-hosted-runner]
  podMetricsEndpoints:
    - port: health
      path: /metrics
      interval: 30s
```

### Sample alert rules

These sample alert rules are a starting point; tune the thresholds for your fleet size:

```yaml theme={null}
# Example Prometheus alert rules for the Claude Code self-hosted runner
# + orchestrator. Tune thresholds for your fleet size and SLOs.
groups:
  - name: claude-code-self-hosted-runner
    rules:
      - alert: ClaudeRunnerPollStale
        expr: claude_code_self_hosted_runner_last_poll_age_seconds > 60
        for: 2m
        labels: {severity: warning}
        annotations:
          summary: "Runner {{ $labels.pod }} has not polled in >60s"
      - alert: ClaudeRunnerVersionDrift
        expr: count(count by (version) (claude_code_self_hosted_runner_info)) > 1
        for: 30m
        labels: {severity: info}
        annotations:
          summary: "Runners are running mixed versions"
      - alert: ClaudeRunnerInitErrorsHigh
        expr: sum by (namespace) (increase(claude_code_self_hosted_runner_session_init_errors_total[10m])) > 3
        for: 5m
        labels: {severity: warning}
        annotations:
          summary: "Sessions are failing before init (checkout hook / git / token / pre-init crash)"
      - alert: ClaudeRunnerPollErrors
        expr: sum by (pod) (rate(claude_code_self_hosted_runner_poll_errors_total[5m])) > 0
        for: 2m
        labels: {severity: warning}
        annotations:
          summary: "Runner {{ $labels.pod }}: PollWork failing ({{ $value | humanize }}/s over 5m)"
      - alert: ClaudeRunnerSessionStartHookErrors
        expr: sum by (namespace) (increase(claude_code_self_hosted_runner_session_start_hook_errors_total[10m])) > 3
        for: 5m
        labels: {severity: warning}
        annotations:
          summary: "SessionStart hooks are failing"

  - name: claude-code-self-hosted-orchestrator
    rules:
      - alert: ClaudeOrchestratorDisconnected
        expr: claude_code_self_hosted_orchestrator_connected == 0
        for: 2m
        labels: {severity: critical}
        annotations:
          summary: "Orchestrator {{ $labels.pod }} cannot reach the Anthropic control plane"
      - alert: ClaudeOrchestratorPollStale
        expr: claude_code_self_hosted_orchestrator_last_poll_age_seconds > 90
        for: 2m
        labels: {severity: warning}
        annotations:
          summary: "Orchestrator {{ $labels.pod }} has not polled in >90s (poll loop waits on hook execution)"
      - alert: ClaudeOrchestratorCircuitBroken
        expr: max by (namespace) (claude_code_self_hosted_orchestrator_queue_circuit_broken_sessions and on (instance) max_over_time(claude_code_self_hosted_orchestrator_connected[2m]) == 1) > 0
        for: 1m
        labels: {severity: critical}
        annotations:
          summary: "Sessions blocked from spawning: {{ $value }}. Read each one's error in the Activity tab, fix the cause, then select Retry"
      - alert: ClaudeOrchestratorPollErrors
        expr: sum by (pod) (rate(claude_code_self_hosted_orchestrator_poll_errors_total[5m])) > 0
        for: 2m
        labels: {severity: warning}
        annotations:
          summary: "Orchestrator {{ $labels.pod }}: PollSpawnHints failing ({{ $value | humanize }}/s over 5m)"
      - alert: ClaudeOrchestratorSpawnHookFailing
        expr: sum by (pod) (increase(claude_code_self_hosted_orchestrator_spawn_hooks_total{result!="ok"}[5m])) > 3
        for: 5m
        labels: {severity: warning}
        annotations:
          summary: "Orchestrator {{ $labels.pod }}: >3 spawn-runner hook failures in 5m"
```

### Alert on lost runners and waiting sessions

To be alerted when runners are lost, sessions wait, or the orchestrator is down, load these Prometheus alert rules beside the [sample alert rules](#sample-alert-rules):

* **[Fixed fleet](/docs/en/self-hosted-environments-deploy#scale-the-fleet)**: `ClaudeRunnersBelowFloor`
* **[On-demand runners](/docs/en/self-hosted-environments-configuration#on-demand-runners)**: `ClaudeOrchestratorSessionsWaiting`, `ClaudeOrchestratorQueueWaitHigh`, and `ClaudeOrchestratorAbsent`

#### Alert when a fixed fleet loses runners

`ClaudeRunnersBelowFloor` fires when fewer registered, scraped runners than the floor are left for 10 minutes:

```yaml theme={null}
groups:
  # Fixed fleets only. With on-demand runners the count follows demand,
  # so ClaudeRunnersBelowFloor would fire whenever demand is low.
  - name: claude-code-self-hosted-fixed-fleet-capacity
    rules:
      - alert: ClaudeRunnersBelowFloor
        expr: (count(claude_code_self_hosted_runner_info{namespace="claude-runners"}) or vector(0)) < 2
        for: 10m
        labels: {severity: critical, namespace: claude-runners}
        annotations:
          summary: "Runners registered and scraped: {{ $value }}, below the floor. Check the runner workloads first, then the scrape targets if all are running."
```

* **Floor**: set the `2` in `expr` to about half your replica count, rounded up. With three replicas keep `2`, and the alert fires when one runner or none is left.
* **Namespace**: replace `claude-runners` in the matcher and in `labels`, and copy the alert for each further namespace. If your targets have no `namespace` label, remove the matcher and the label, or the alert reads 0 and fires.
* **`ClaudeRunnerPollStale` and `ClaudeRunnerPollErrors`**: keep them loaded from the [sample alert rules](#sample-alert-rules), because `ClaudeRunnersBelowFloor` still counts a runner that can't poll

#### Alert when sessions wait for on-demand runners

`ClaudeOrchestratorSessionsWaiting` fires when the number of sessions waiting for a runner stays above 0 for 10 minutes. `ClaudeOrchestratorQueueWaitHigh` fires when over 1% of queue waits in the last 10 minutes exceeded 160 seconds, and that holds for 5 minutes:

```yaml theme={null}
groups:
  # On-demand runners only. Needs no edit for the namespace.
  - name: claude-code-self-hosted-on-demand-capacity
    rules:
      - alert: ClaudeOrchestratorSessionsWaiting
        expr: |
          max by (namespace) (
            claude_code_self_hosted_orchestrator_pool_pending_sessions
            and on (instance)
            max_over_time(claude_code_self_hosted_orchestrator_connected[2m]) == 1
          ) > 0
        for: 10m
        labels: {severity: warning}
        annotations:
          summary: "Sessions waiting for a runner: {{ $value }}, above the threshold for 10 minutes. Check claude_code_self_hosted_orchestrator_spawn_hooks_total by result, then runner workloads that don't start."
      - alert: ClaudeOrchestratorQueueWaitHigh
        expr: |
          histogram_quantile(0.99, sum by (namespace, le) (
            rate(claude_code_self_hosted_orchestrator_session_queue_wait_seconds_bucket[10m])
          )) > 160
        for: 5m
        labels: {severity: warning}
        annotations:
          summary: "Over 1% of queue waits in the last 10 minutes exceeded 160 seconds. Check whether ClaudeOrchestratorDisconnected is firing, then claude_code_self_hosted_orchestrator_spawn_hooks_total by result and claude_code_self_hosted_orchestrator_spawn_hook_duration_seconds."
```

* **Threshold**: if some session is always waiting, raise the `> 0` in `ClaudeOrchestratorSessionsWaiting` above the number you usually see
* **`ClaudeOrchestratorDisconnected`**: keep it loaded from the [sample alert rules](#sample-alert-rules), because `ClaudeOrchestratorSessionsWaiting` stops firing about 2 minutes after the last orchestrator in the namespace disconnects

#### Alert when the orchestrator is down

To learn that the [orchestrator](/docs/en/self-hosted-environments-configuration#on-demand-runners) itself is down, load `ClaudeOrchestratorAbsent`. It fires when no orchestrator in the namespace has been scraped for 5 minutes:

```yaml theme={null}
groups:
  # On-demand runners only. Replace claude-runners with the orchestrator's namespace.
  - name: claude-code-self-hosted-on-demand-orchestrator
    rules:
      - alert: ClaudeOrchestratorAbsent
        expr: absent(claude_code_self_hosted_orchestrator_connected{namespace="claude-runners"})
        for: 5m
        labels: {severity: critical}
        annotations:
          summary: "No orchestrator has been scraped for 5 minutes. If it's down, no on-demand runner starts, and sessions wait. Check the orchestrator workload first, then its scrape target if it's running."
```

* **Namespace**: replace `claude-runners` with the orchestrator's namespace, and copy the alert for each further namespace that runs an orchestrator. If your targets have no `namespace` label, remove the matcher, or the alert fires after 5 minutes and stays on.
* **Prometheus servers that don't scrape the orchestrator**: leave the alert out of their rule files, because on such a server it fires after 5 minutes and stays on
* **Don't rely on the orchestrator's other alerts**: they read metrics that the orchestrator itself serves. `ClaudeOrchestratorSessionsWaiting`, `ClaudeOrchestratorQueueWaitHigh`, and the orchestrator's [sample alert rules](#sample-alert-rules) all stop firing within about 10 minutes of the orchestrator going down.

### Pass through session-child metrics

Each session runs in its own child process with its own OpenTelemetry metrics; at `--capacity` above one, the runner rewrites how those child metrics are exposed. Setting `OTEL_METRICS_EXPORTER=prometheus` on the runner host and `CLAUDE_CODE_ENABLE_TELEMETRY=1` in the session's environment, for example from your [wrapper script](/docs/en/self-hosted-environments-configuration#wrapper-scripts) or the runner's own environment, which sessions inherit, re-exposes each child's counter and gauge instruments on the runner's own `/metrics` endpoint, alongside the runner's series. The runner rewrites the child's exporter to push over OTLP to a loopback-only receiver on the health port, tags each series with `session_id` and `client_platform` labels, and evicts a session's series when that session ends. Histograms don't pass through, and a child metric whose name would collide with the runner's own prefix is dropped.

At the default `--capacity 1`, the rewrite doesn't apply: the session's child binds its own Prometheus endpoint on port 9464 as usual.

#### Join a session's metrics to the runner's

To see what idle sessions have cost, join the runner's `claude_code_self_hosted_runner_session_idle_seconds` to Claude Code's cost metric on `ccr_session_id`. The runner's metric doesn't carry that label, so give it one with `label_replace`, as in this query:

```text theme={null}
sum by (ccr_session_id) (claude_code_cost_usage_total)
and on (ccr_session_id)
label_replace(
  claude_code_self_hosted_runner_session_idle_seconds > 600,
  "ccr_session_id", "cse_$1", "session_id", "session_(.*)"
)
```

The query returns one result per session idle for over ten minutes: the cost in US dollars its Claude Code process has counted so far. To join another Claude Code metric, replace `claude_code_cost_usage_total` in the query. The query works at any `--capacity`.

* **`session_id`**: on port 9464, that label on Claude Code metrics holds Claude Code's own [`session.id`](/docs/en/monitoring-usage#standard-attributes), which matches no runner series. A join on it returns nothing, so join on `ccr_session_id`.
* **Claude Code metrics have no `ccr_session_id`**: check that [`OTEL_METRICS_INCLUDE_SESSION_ID`](/docs/en/monitoring-usage#metrics-cardinality-control) isn't set to `false`

### Session lifecycle counter semantics

The `sessions_started_total`, `sessions_completed_total`, `sessions_failed_total`, and `sessions_interrupted_total` counters classify each session by how it ended. Every spawned session child increments `sessions_started_total` at spawn time, and exactly one of the other three increments at exit, so `sessions_started_total` minus the sum of the other three equals the number of session children currently running.

* `completed`: the session ended cleanly. This covers the child exiting on its own with code `0`, the session being archived or deleted while the child was still connected, and the runner handing the slot back cleanly: releasing the session at the idle timeout, the retire time, or the `--kill-session-after-min` limit; a startup timeout; or a server-side deassign the poll loop noticed before the child exited. Increments `sessions_completed_total`.
* `failed`: the child exited on its own with a non-zero code, either a crash or a setup failure after spawn. Increments `sessions_failed_total`.
* `interrupted`: the runner terminated the child for an operational reason that's neither a session success nor a runner fault, such as a drain, or terminating a session that was still on the runner when the [`SELF_HOSTED_RUNNER_MAX_LIFETIME_GRACE_MS`](#environment-variable-only-settings) grace window after its `--kill-session-after-min` limit ended. A Kubernetes rolling restart sending `SIGTERM` is one example of a drain. Increments `sessions_interrupted_total`.

Before v2.1.260, the runner terminated every session that reached its `--kill-session-after-min` limit and counted it in `sessions_interrupted_total`.

The [`post-session` hook](/docs/en/self-hosted-environments-configuration#post-session)'s `CLAUDE_RUNNER_EXIT_REASON` variable classifies clean handoffs differently from these counters. The hook reports these events as `interrupted`: a release, a startup timeout, a server deassign, and an archive or delete that the poll noticed first. These counters record the same events as `completed`, because the slot was handed back cleanly. If you reconcile hook receipts against `sessions_completed_total` directly, you undercount completions.

On a one-shot environment, `--capacity 1` with the default `--drain-grace-sec 0`, each runner process exits moments after its one session ends. `sessions_completed_total`, `sessions_failed_total`, and `sessions_interrupted_total` increment only at session end, right before that exit, so a Prometheus scrape every 15 to 60 seconds rarely catches the increment before the runner's series disappears; these three end-of-session counters are the terminal counters the rest of this section refers to. `sessions_started_total` increments at spawn and stays visible for the life of the session, so it reliably shows up, but on a one-shot environment it reads closer to "sessions currently running" than a cumulative count.

Use the series in this table for the corresponding goal instead of the terminal counters:

| Goal | Use |
| :- | :- |
| Throughput | `claude_code_self_hosted_orchestrator_spawn_hooks_total{result="ok"}`, a counter on the long-lived orchestrator that increments once per successful `spawn-runner` hook and stays meaningful under `rate()`. It counts hook invocations rather than sessions, so pre-warming and repeated spawns for the same session diverge it from session counts. |
| Utilization | `sum(claude_code_self_hosted_runner_active_sessions)` against `sum(claude_code_self_hosted_runner_capacity)`, both gauges valid at every scrape regardless of runner lifetime |
| Backlog | `claude_code_self_hosted_orchestrator_pool_pending_sessions` for queue depth, and `claude_code_self_hosted_orchestrator_queue_circuit_broken_sessions`, alerting if above zero |
| Failures | `claude_code_self_hosted_runner_sessions_failed_total`, best effort: real crashes after spawn do increment it, and `rate()` is meaningful on runners that outlive their sessions with `--drain-grace-sec` above `0`. A one-shot environment has the same scrape-window problem as the other terminal counters, so treat any non-zero value you do see as worth investigating. Failures before spawn, such as a checkout hook failure, git preparation, or a token issue, appear only in `session_init_errors_total`. |

The `orchestrator_*` rows exist only on environments running the [on-demand orchestrator](/docs/en/self-hosted-environments-configuration#on-demand-runners). On a fixed fleet whose runners outlive their sessions, with `--drain-grace-sec` above `0`, use `sum(rate(claude_code_self_hosted_runner_sessions_started_total[5m]))` for throughput; on a one-shot fleet that series has the same scrape-window problem as the terminal counters, so rely on the queued-sessions count instead. Check backlog on the environment's **Activity** tab, on the [**Cloud environments** admin page](https://claude.ai/admin-settings/cloud-environments): the runners don't export a queue-depth series.

To report a session's outcome, use the [`post-session` hook](/docs/en/self-hosted-environments-configuration#post-session) instead of the session lifecycle counters.

## What's next

* [Self-hosted environments](/docs/en/self-hosted-environments): the environment, runner, and session model; the [quickstart](/docs/en/self-hosted-environments-quickstart) and [Deploy to production](/docs/en/self-hosted-environments-deploy) hold setup and operations
* [Customize sessions](/docs/en/self-hosted-environments-configuration): wrapper scripts, lifecycle hooks, and on-demand runners
* [Verify session identity](/docs/en/self-hosted-environments-identity): the session token, its claims, and how to verify it