# Test self-hosted environments end to end
Source: https://code.claude.com/docs/en/self-hosted-environments-testing

Verify a self-hosted runner image from CI: dispatch a session with the CLI, read Claude's replies through a Stop hook, and script the full loop.

> [!NOTE]
>
> Self-hosted environments are in public beta on Team and Enterprise plans; [Availability and limitations](/docs/en/self-hosted-environments#availability-and-limitations) covers the enablement path. This page is the CI test recipe; see the [quickstart](/docs/en/self-hosted-environments-quickstart) for setup and [Deploy to production](/docs/en/self-hosted-environments-deploy) for the fleet recipes.

In a [self-hosted environment](/docs/en/self-hosted-environments), Claude Code [cloud sessions](/docs/en/claude-code-on-the-web) run on a runner image you build and maintain. Before rolling a new image to your production environment, drive a full session against a test environment from a script: create a session, read Claude's reply, send a follow-up, and read that reply too. This is the shape of a CI smoke test that verifies your runner image, git access, and any custom tools before you promote a change.

This recipe assumes you've already [set up an environment and a runner](/docs/en/self-hosted-environments-quickstart#set-up-an-environment-and-runner), and that your CI job starts the runner process on the same host as the test script. A Stop hook you install on the runner writes each turn's final reply to a local file, and the script reads it from there. If your test runners are on separate infrastructure, see [Remote test runners](#remote-test-runners).

## Install the capture hook on your test runner

The read-back works through a Claude Code [Stop hook](/docs/en/hooks#stop): when Claude finishes a turn, the hook receives the final assistant message as `last_assistant_message` in its stdin JSON and appends it to `$E2E_REPLY_DIR/<session_id>.txt`. Install it the same way as the [commit-nudge Stop hook](/docs/en/self-hosted-environments-configuration#prompt-sessions-to-push-their-work), on the runner host's `~/.claude/`, which the runner seeds into every session.

### Save the hook files

Save the two files below on the runner host:

* The settings block: merge into `~/.claude/settings.json` on the runner host
* The script: save as `~/.claude/hooks/e2e-stop-hook-capture.sh` on the runner host and make it executable

```json theme={null}
{
  "hooks": {
    "Stop": [
      {
        "hooks": [
          {
            "type": "command",
            "timeout": 10,
            "command": "\"$CLAUDE_CONFIG_DIR/hooks/e2e-stop-hook-capture.sh\""
          }
        ]
      }
    ]
  }
}
```

```sh theme={null}
#!/bin/sh
# Stop hook for testing a self-hosted environment end to end: writes each
# turn's final assistant reply to $E2E_REPLY_DIR/<session_id>.txt so a
# co-located test driver can read it without calling the Anthropic API.
# Install on the TEST runner only. Requires jq.

# No-op unless the driver is listening. Never fail the turn.
[ -n "${E2E_REPLY_DIR:-}" ] && [ -d "$E2E_REPLY_DIR" ] || exit 0

# CLAUDE_CODE_REMOTE_SESSION_ID is exported in cse_... form; the session
# id the dispatch CLI prints is in session_... form. Same id, different
# prefix.
sid=$(printf '%s' "${CLAUDE_CODE_REMOTE_SESSION_ID:-}" | sed 's/^cse_/session_/')
[ -n "$sid" ] || exit 0

# last_assistant_message is absent when the final assistant turn had no
# text, such as a tool-use-only turn. The `// empty` filter makes that a
# zero-byte write rather than the literal string "null".
jq -r '.last_assistant_message // empty' >> "$E2E_REPLY_DIR/$sid.txt" 2>/dev/null
exit 0
```

### Before you start the runner

The hook has these requirements:

* Install it before you start the runner. The runner snapshots `~/.claude/` once at startup, so a hook added to a running runner takes effect only after a restart.
* Export `E2E_REPLY_DIR` to the runner process. The hook is a no-op when the variable is unset or the directory doesn't exist, so set it wherever you start the runner, such as the systemd unit, pod spec, or CI step. The test script below requires it too.

Install this hook only on runners serving your test environment. It writes every session's final reply to disk whenever `E2E_REPLY_DIR` exists, which is harmless on a throwaway CI runner but not something to carry into a production-environment runner image where the variable might be set by accident.

## Run the test loop

The `--environment` and `--ref` dispatch flags require Claude Code v2.1.224 or later on the machine that runs the script, the same floor as the runner itself. With the hook in place and a runner started on this host, the test script:

1. Creates a session on the test environment with `claude -p "<prompt>" --environment <environment-id> --output-format json`. Run the command from a git checkout so the CLI can auto-detect the repository from the `origin` remote. The optional `--ref <branch>` bases the session's checkout on a named ref. The command exits without waiting for Claude's reply. What it prints tells your script the outcome:
   * **Session created**: one line of JSON such as `{"ok":true,"session_id":"session_...","title":"...","url":"...","pool_id":"..."}`
   * **Session creation failed**: the line `{"ok":false,"error":"..."}`, and the command exits with status 1
   * **Some earlier errors**, such as cloud sessions being unavailable for your organization or a missing prompt: the error on stderr with no JSON line, and the command exits with status 1
2. Waits for the reply to appear in `$E2E_REPLY_DIR/<session_id>.txt`, written by the Stop hook on the runner once the turn completes.
3. Sends a follow-up with `claude -p "<message>" --cloud <session_id> --output-format json` (see [Send a follow-up message to a running session](/docs/en/claude-code-on-the-web#send-follow-ups-from-the-cli)), which posts a user event to the existing session and exits.
4. Waits for the follow-up's reply the same way as step 2.

### `--environment` dispatch behavior

Claude Code creates the session, prints the session ID and a link to it, and exits.

The flag takes precedence over the [`remote.defaultEnvironmentId`](/docs/en/settings-reference#remote-defaultenvironmentid) setting. It doesn't support `--output-format stream-json`, and can't be combined with flags that resume, attach to, or preconfigure a session, such as `--resume`, `--continue`, `--teleport`, `--session-id`, or `--init-only`. `--cloud` is rejected with a session ID or URL, and in non-interactive runs when it carries a description. A bare `--cloud` is treated as absent. From a terminal, you can pass the task as the `--cloud` description instead of a positional prompt.

## Example script

The example script runs on the same machine as the test runner. Before you run it, prepare that machine:

* **Repository checkout**: run the script from a git checkout of the repository you want the session to work in.
* **Runner**: start a runner on this host with the capture hook installed and `E2E_REPLY_DIR` exported.
* **Sign-in**: sign in with a claude.ai account on the machine that runs the script, as [Authenticate from CI](#authenticate-from-ci) describes.
* **Environment ID**: set `CLAUDE_TEST_ENVIRONMENT_ID` to your test environment's `ccpool_...` ID, shown in the environment's detail dialog on the admin page or returned by the [create-environment call](#create-a-dedicated-test-environment).

The script below runs the full loop against `$CLAUDE_TEST_ENVIRONMENT_ID` and asserts on a sentinel phrase in each reply.

```bash theme={null}
#!/usr/bin/env bash
# End-to-end test against a self-hosted environment, using Stop-hook read-back.
# Prereqs: `claude auth login` has been run on this machine (see "Authenticate
# from CI" below); jq is installed; CLAUDE_TEST_ENVIRONMENT_ID names an
# environment whose runner is the one on this host, with the capture hook
# installed and E2E_REPLY_DIR in its environment.

set -euo pipefail

: "${CLAUDE_TEST_ENVIRONMENT_ID:=${CLAUDE_TEST_POOL_ID:-}}"  # CLAUDE_TEST_POOL_ID is the legacy spelling
: "${CLAUDE_TEST_ENVIRONMENT_ID:?set CLAUDE_TEST_ENVIRONMENT_ID to a ccpool_... id served by a runner on this host}"
: "${E2E_REPLY_DIR:?set E2E_REPLY_DIR to the directory the Stop hook on your test runner writes to, and export it to the runner process}"
: "${TEST_REPO_REF:=main}"

[ -d "$E2E_REPLY_DIR" ] || {
  echo "FAIL: E2E_REPLY_DIR ($E2E_REPLY_DIR) does not exist. The Stop hook on the runner needs it." >&2
  exit 1
}

# Waits until $E2E_REPLY_DIR/<session_id>.txt contains $2, or fails after
# 90 seconds. Tune the timeout to your environment's cold-start time. The
# file is written by the Stop hook on the runner.
await_reply() {
  local expect="$2" f="$E2E_REPLY_DIR/$1.txt"
  local deadline=$(($(date +%s) + 90))
  while :; do
    if [ -f "$f" ] && grep -qF -- "$expect" "$f"; then
      return
    fi
    [ "$(date +%s)" -lt "$deadline" ] || {
      echo "FAIL: '$expect' not in $f within 90s. The Stop hook on the runner did not write it." >&2
      echo "-- $E2E_REPLY_DIR contents --" >&2; ls -la "$E2E_REPLY_DIR" >&2
      [ -f "$f" ] && { echo "-- $f --" >&2; cat "$f" >&2; }
      exit 1
    }
    sleep 1
  done
}

# 1. Create the session on the test environment. Run from a git checkout
# so the CLI can auto-detect the repo. --ref pins the checkout to a named
# ref.
TURN1="e2e-probe-$(date +%s)-$$: say exactly 'ok: custom tools are reachable' and nothing else"
EXPECT1="ok: custom tools are reachable"
create_json=$(claude -p "$TURN1" --environment "$CLAUDE_TEST_ENVIRONMENT_ID" \
  --ref "$TEST_REPO_REF" --output-format json < /dev/null)
echo "create: $create_json"
SESSION_ID=$(jq -er '.session_id' <<<"$create_json")

# 2. Wait for the turn-1 reply.
await_reply "$SESSION_ID" "$EXPECT1"
echo "turn-1 reply ok"

# 3. Post a follow-up via the CLI.
TURN2="e2e-probe-followup-$(date +%s): say exactly 'ok: follow-up delivered' and nothing else"
EXPECT2="ok: follow-up delivered"
followup_json=$(claude -p "$TURN2" --cloud "$SESSION_ID" --output-format json < /dev/null)
echo "followup: $followup_json"
jq -e '.ok == true' <<<"$followup_json" >/dev/null

# 4. Wait for the turn-2 reply.
await_reply "$SESSION_ID" "$EXPECT2"
echo "turn-2 reply ok"

echo "PASS: test-environment round-trip (session $SESSION_ID)"
```

Replace the `TURN1`/`TURN2` prompts and `EXPECT1`/`EXPECT2` sentinels with whatever exercises your setup, such as asking Claude to run one of your custom MCP tools and asserting on its output.

## Remote test runners

If your test runners are on separate infrastructure, such as a persistent Kubernetes fleet your CI job can't share a filesystem with, swap the file write in the Stop hook for a POST to an endpoint your driver listens on:

```sh theme={null}
#!/bin/sh
# Variant of the capture hook for runners on separate infrastructure.
# Set E2E_REPLY_URL on the runner to an endpoint the driver controls.
[ -n "${E2E_REPLY_URL:-}" ] || exit 0
sid=$(printf '%s' "${CLAUDE_CODE_REMOTE_SESSION_ID:-}" | sed 's/^cse_/session_/')
[ -n "$sid" ] || exit 0
jq -r '.last_assistant_message // empty' | \
  curl -fsS -X POST --data-binary @- "$E2E_REPLY_URL/$sid" >/dev/null 2>&1
exit 0
```

On the driver side, run anything that accepts the POST and holds the reply until the test asks for it, such as a small HTTP listener inside the CI job or a webhook receiver you already run. The hook runs on your infrastructure, so the endpoint only needs to be reachable from your runners.

## Authenticate from CI

Both `claude -p ... --environment` and `claude -p ... --cloud` authenticate with a claude.ai OAuth token; API keys, such as `sk-ant-xxxxx`, aren't accepted for either call.

### Long-lived CI host

Run `claude auth login` once interactively on the machine that executes the script, using a dedicated user account for automation. Claude Code stores the token in the OS keychain on macOS, or in `~/.claude/.credentials.json` on Linux and Windows. On a macOS host whose Keychain can't be written, as is typical in an SSH session where the login Keychain stays locked, Claude Code stores the token in `~/.claude/.credentials.json` there too. See [Credential management](/docs/en/authentication#credential-management).

The CLI refreshes the short-lived access token automatically, but the underlying refresh-token grant is capped at 30 days from the initial login. Re-run `claude auth login` interactively on that host before the login's [earliest end date](/docs/en/authentication#check-when-a-stored-login-ends).

### Ephemeral CI runners

There is no long-lived CI token for this today. The scope that grants cloud-session control, `user:sessions:claude_code`, is capped server-side at 30 days, so `claude setup-token`, which mints a one-year inference-only token, doesn't cover it. The [environment secret](/docs/en/self-hosted-environments-quickstart#set-up-an-environment-and-runner) isn't accepted either, since it only authorizes a runner to register with the environment, not to create sessions.

Run `claude -p` from a [long-lived CI host](#long-lived-ci-host) instead. Contact your Anthropic account team if you need a machine-identity path that isn't bound to a human account.

## Create a dedicated test environment

Create and delete environments programmatically so each CI run gets a clean one; the runner your CI job starts registers into the fresh environment. The create and delete calls below are the same endpoints that the **Cloud environments** admin page on claude.ai uses, and they require the `anthropic-beta: ccr-byoc-2025-07-29` header.

### Mint the admin token

`$ADMIN_TOKEN` is a claude.ai OAuth access token for an account that holds an Owner role, minted the same way as [Authenticate from CI](#authenticate-from-ci):

* **Mint it**: run `claude auth login` with an account that holds an Owner role, then read the current access token from wherever [Long-lived CI host](#long-lived-ci-host) says Claude Code stored it.
* **Read it fresh each run**: the CLI rotates the access token, and the same 30-day refresh-grant cap applies, so don't store a copy.
* **Pass it via stdin**: as the example does, so the token never lands in curl's argument list or your build log.

### Create the environment

Capture the response without echoing it: `pool_secret` is a long-lived credential that can register runners into the environment, so store it as a masked CI secret and print only the environment ID. The `-H @-` form that keeps the token out of the process list requires curl 7.55 or later; older curl treats `@-` as a literal header and sends the request without authorization.

```bash theme={null}
create=$(curl -fsS -X POST -H @- \
  -H "anthropic-beta: ccr-byoc-2025-07-29" -H "anthropic-version: 2023-06-01" \
  -H "content-type: application/json" \
  -d '{"name":"ci-test-environment"}' \
  https://api.anthropic.com/v1/code/runners/self-hosted/pools \
  <<<"Authorization: Bearer $ADMIN_TOKEN")
ENVIRONMENT_ID=$(jq -er .pool.pool_id <<<"$create")
ENVIRONMENT_SECRET=$(jq -er .pool_secret <<<"$create")
```

Until an [Owner turns on **Allow self-hosted environments**](/docs/en/self-hosted-environments#availability-and-limitations) for the organization, the call fails with a `403` `permission_error` reading `self-hosted runners are disabled by your organization's policy`.

To run the test script in the new environment, follow these steps on this host:

1. To let the script read Claude's replies, export `E2E_REPLY_DIR` and [install the capture hook](#install-the-capture-hook-on-your-test-runner).
2. Start a runner with `SELF_HOSTED_RUNNER_ENVIRONMENT_SECRET=$ENVIRONMENT_SECRET` and `--lock-to-account <email>`, using the email address that `claude -p` is signed in with. The lock keeps other people's sessions away from this host's Claude sign-ins.
3. Export `CLAUDE_TEST_ENVIRONMENT_ID` with the value of `$ENVIRONMENT_ID`.
4. Run the [test script](#example-script).

### Delete the environment

Delete the environment when the run finishes, so each CI run starts clean:

```bash theme={null}
curl -fsS -X DELETE -H @- \
  -H "anthropic-beta: ccr-byoc-2025-07-29" -H "anthropic-version: 2023-06-01" \
  "https://api.anthropic.com/v1/code/runners/self-hosted/pools/$ENVIRONMENT_ID" \
  <<<"Authorization: Bearer $ADMIN_TOKEN"
```