# Configure server-managed settings
Source: https://code.claude.com/docs/en/server-managed-settings

Centrally configure Claude Code for your organization through server-delivered settings, without requiring device management infrastructure.

Server-managed settings let organization Owners centrally configure Claude Code from [**Organization settings > Claude Code > Managed settings**](https://claude.ai/admin-settings/claude-code) in the claude.ai console. Claude Code clients fetch these settings automatically when users authenticate with an eligible credential on a platform where server-managed delivery is supported. See [Platform availability](#platform-availability) for the credentials and platforms that qualify.

> [!NOTE]
>
> Server-managed settings are available for [Claude for Teams](https://claude.com/pricing?utm_source=claude_code\&utm_medium=docs\&utm_content=server_settings_teams#team-&-enterprise) and [Claude for Enterprise](https://anthropic.com/contact-sales?utm_source=claude_code\&utm_medium=docs\&utm_content=server_settings_enterprise) customers.
>
> If you set your provider or gateway at claude.ai under [**Organization settings > Desktop 3P**](https://claude.ai/admin-settings/desktop-deployment), follow the [Enterprise Admin Console guide](https://claude.com/docs/third-party/claude-desktop/admin-console-claude-code) instead.

## Requirements

To use server-managed settings, you need:

* Claude for Teams or Claude for Enterprise plan
* The Owner or Primary Owner role in your Claude organization, to view and edit the configuration
* Network access to `api.anthropic.com`

## Choose between server-managed and endpoint-managed settings

Claude Code supports two approaches for centralized configuration. Server-managed settings deliver configuration from Anthropic's servers. [Endpoint-managed settings](/docs/en/managed-settings#delivery-mechanisms) are deployed directly to devices through native OS policies (macOS managed preferences, Windows registry) or managed settings files.

| Approach | Best for | Security model |
| :- | :- | :- |
| **Server-managed settings** | Organizations without MDM, or users on unmanaged devices | Settings that Claude Code fetches from Anthropic's servers at startup and refreshes hourly during the session |
| **[Endpoint-managed settings](/docs/en/managed-settings#delivery-mechanisms)** | Organizations with MDM or endpoint management | Settings deployed to devices via MDM configuration profiles, registry policies, or managed settings files |

If your devices are enrolled in an MDM or endpoint management solution, endpoint-managed settings provide stronger security guarantees because the settings file can be protected from user modification at the OS level. Endpoint-managed settings don't reach [cloud sessions](/docs/en/model-config#surface-coverage) in Anthropic-hosted environments, so organizations whose developers run cloud sessions should configure server-managed settings as well. Sessions in a [self-hosted environment](/docs/en/self-hosted-environments) also read the managed settings file in the runner image. The [settings precedence](#settings-precedence) below says when that file applies.

## Configure server-managed settings

**1. Open the admin console**

In the claude.ai console, go to [**Organization settings > Claude Code > Managed settings**](https://claude.ai/admin-settings/claude-code).

In a Team or Enterprise organization, if the page says you don't have access, ask an [Owner or Primary Owner](#access-control) to make the change.

**2. Define your settings**

Add your configuration as JSON. All [settings available in `settings.json`](/docs/en/settings-reference#all-settings) are supported except those restricted to OS-level policy delivery; see [Current limitations](#current-limitations) for that short list. This includes [hooks](/docs/en/hooks), [environment variables](/docs/en/env-vars), and [managed-only settings](/docs/en/managed-settings#managed-only-settings) like `allowManagedPermissionRulesOnly`.

This example enforces a permission deny list, turns off `bypassPermissions` mode, and limits which [permission rules](/docs/en/settings-reference#allowmanagedpermissionrulesonly) from developers' settings apply:

```json theme={null}
{
  "permissions": {
    "deny": [
      "Bash(curl *)",
      "Read(./.env)",
      "Read(./.env.*)",
      "Read(./secrets/**)"
    ],
    "disableBypassPermissionsMode": "disable"
  },
  "allowManagedPermissionRulesOnly": true
}
```

These deny rules have limits:

* **`Bash(curl *)`**: matches `curl` [as Claude writes it](/docs/en/permissions#bash-rule-limits) and misses `sh -c 'curl …'`. For network enforcement that doesn't depend on the command text, add a [sandbox block with `allowManagedDomainsOnly`](/docs/en/sandbox-admin-config).
* **`Read` rules**: with these rules alone, programs such as [scripts](/docs/en/permissions#what-read-and-edit-rules-cover) and [MCP servers](/docs/en/permissions#limit-file-access-through-mcp-servers) can still open the denied files. To limit which MCP servers your developers can run, [set a managed MCP allowlist](/docs/en/managed-mcp#restrict-the-allowlist-to-managed-settings-only).

Hooks use the same format as in `settings.json`.

This example runs an audit script after `Edit` and `Write` tool calls across the organization:

```json theme={null}
{
  "hooks": {
    "PostToolUse": [
      {
        "matcher": "Edit|Write",
        "hooks": [
          { "type": "command", "command": "/usr/local/bin/audit-edit.sh" }
        ]
      }
    ]
  }
}
```

Because hooks execute shell commands, users approve them first when Claude Code [asks for approval](#security-approval-dialogs).

To configure the [auto mode](/docs/en/permission-modes#eliminate-prompts-with-auto-mode) classifier so it knows which repos, buckets, and domains your organization trusts, deliver an `autoMode` block the same way; see [Configure auto mode](/docs/en/auto-mode-config) for how the `autoMode` entries affect what the classifier blocks and important warnings about the `environment`, `allow`, `soft_deny`, and `hard_deny` fields.

**3. Save and deploy**

Save your changes, even if you see [an error for a valid setting](#editor-error-for-a-valid-setting). Claude Code clients receive the updated settings on their next startup or hourly polling cycle.

### Managed settings editor shows an error for a valid setting

You can still save when the managed settings editor on claude.ai shows `Errors detected in schema`. The editor's schema can lag behind Claude Code releases. If the underlined part of your JSON is a documented [setting value](/docs/en/settings-reference#all-settings) or [hook event](/docs/en/hooks#hook-events) and isn't a duplicate key, click **Save with errors**. Claude Code [validates your settings](#invalid-entries-in-delivered-settings) when it loads them.

### Verify settings delivery

To confirm that managed permission rules are active, have a user restart Claude Code and run `/permissions` to view their effective permission rules.

In a session, have the user run `/status`. The [`Setting sources` line](/docs/en/managed-settings#read-the-source-in-/status) lists `Enterprise managed settings` with `remote` in parentheses when server-managed settings apply.

To check the fetch outcome on a specific machine, have the user run `claude doctor` and read the `Managed settings (remote)` line. Requires Claude Code v2.1.248 or later. The line reports one of four outcomes:

* The delivered settings loaded
* Your organization has no server-managed settings configured
* The fetch failed, with the cause and whether a cached policy still applies
* Claude Code skipped the fetch, with the reason. See [Platform availability](#platform-availability) for the providers and configurations that skip it

While the fetch is still in progress, the line reports that instead.

In a running session, `/status` shows the same line after a failed fetch, and for some skipped-fetch causes, such as a third-party provider variable or a custom `ANTHROPIC_BASE_URL` exported in the user's shell.

### Give groups different settings

On an Enterprise plan, you can give each group of members its own configuration instead of one organization-wide configuration. If your organization has [HIPAA enabled](/docs/en/hipaa-setup), group configurations aren't available yet. Each group must already exist, either synced from your identity provider through SCIM or as a custom group you manage in the admin console.

Each member receives at most one configuration, the same on every device:

* **A member of a group with a configuration**: the configuration ranked highest among their groups
* **Anyone else**, including a member whose only group with a configuration was deleted: the catch-all configuration, if you set one

Configurations don't merge with each other or with the organization-wide configuration, so each one must hold every setting you want that group to have. To apply a restriction to every member, put it in every group configuration and in the catch-all.

Members keep receiving the organization-wide configuration until the last of these steps, so you can set up and test everything first:

**1. Add a configuration for each group**

In [**Organization settings > Claude Code > Managed settings**](https://claude.ai/admin-settings/claude-code), click **Add configuration**, pick the group, and choose a starting point. To loosen policy for a group, pick a group that your identity provider syncs, so that no one can add themselves to it in the admin console.

To keep what members have today and change a few settings, start from a copy of your organization-wide configuration. Edit the configuration and save it.

**2. Set the catch-all**

Click **Set** on **Everyone else** and add the JSON for members who match no group configuration. To leave them with what they have today, paste in your organization-wide configuration. If you skip this step, their local sessions receive no server-managed settings, and any [endpoint-managed settings](/docs/en/managed-settings#delivery-mechanisms) on the device still apply.

**3. Rank the groups**

Drag the configurations into order. A member of several groups receives only the highest-ranked configuration, so put your most restrictive or most specific groups at the top.

**4. Check who gets what**

Under **Check effective settings** at the bottom of the page, search for a member to see which configuration they would receive. Check a member from each group, a member of several groups, and a member who matches no group configuration.

**5. Switch to group-based mode**

Click **Switch to group-based configurations** in the banner at the top of the page and confirm. Members receive their configurations within about an hour, apart from the [keys that apply only at the next launch](#fetch-and-caching-behavior). To go back, switch to organization-wide mode from the same banner: the organization-wide configuration applies again, if you have one, and your group configurations are kept.

A group's model limits hold in local Claude Code sessions. Cloud sessions are held to the [`availableModels`](/docs/en/model-config#restrict-model-selection) list in the catch-all. Without a catch-all, that list comes from your organization-wide configuration, even after you switch to group-based mode. If you omit `availableModels` from the catch-all, members aren't limited by that list in cloud sessions.

On Enterprise plans, claude.ai [doesn't apply an `availableModels` list from server-managed settings to Cowork](/docs/en/model-config#when-the-allowlist-limits-cowork), whichever mode you use.

If you use a group's configuration to set where API requests go, that applies only to Claude Code, not to other tools that call the API.

#### Restore an earlier version of a group configuration

To see or restore an earlier version of a group configuration or the catch-all, use its version menu:

**1. Open the configuration**

In [**Organization settings > Claude Code > Managed settings**](https://claude.ai/admin-settings/claude-code), open the configuration and select the **Advanced** tab.

**2. Choose a version**

In the version menu beside `settings.json`, choose a version by when it was saved and who saved it, and read its settings. Someone who has left your organization shows as **Unknown organization member**.

**3. Restore the version**

Click **Restore this version**, which saves its settings as the newest version. Members who receive that configuration get the restored settings within about an hour, apart from the [keys that apply only at the next launch](#fetch-and-caching-behavior).

To get settings from when the group used your organization-wide configuration, open the [organization-wide configuration](https://claude.ai/admin-settings/claude-code/managed-settings/org-wide). If you need an older version, choose it from that page's version menu. Then copy the settings into the group's configuration. If you click **Restore this version** on the organization-wide page, you change the organization-wide configuration.

You can't restore a group configuration or the catch-all after you delete it, so copy its settings first. Before you remove a secret from a configuration, see what [stays in earlier versions](#security-considerations).

#### Copy a setting into group configurations from a script

To copy a setting into every group configuration and the catch-all from a script, use the [Claude Code Managed Settings API](https://platform.claude.com/docs/en/api/beta/organization/claude_code/managed_settings), which is in beta. Only the Primary Owner can create the [Admin API key](https://platform.claude.com/docs/en/manage-claude/admin-api-keys#create-a-key-for-a-claude-enterprise-organization) it requires. Send each configuration's full settings in its own request, including the copied setting, because the API replaces the stored settings.

### Access control

The following roles can manage server-managed settings:

* **Primary Owner**
* **Owner**

Restrict access to trusted personnel, as settings changes can apply to all users in the organization.

### Managed-only settings

Most [settings keys](/docs/en/settings-reference#all-settings) work in any scope. A handful of keys are only read from managed settings and have no effect when placed in user or project settings files. See [managed-only settings](/docs/en/managed-settings#managed-only-settings) for the permission and plugin controls, or read the Scope column of the [All settings](/docs/en/settings-reference#all-settings) index for the full set.

### Current limitations

Server-managed settings have the following limitations:

* On a Team plan, settings apply uniformly to all users in the organization. [Group configurations](#give-groups-different-settings) require an Enterprise plan. Before you move from Enterprise to Team, copy the settings members need into your [organization-wide configuration](https://claude.ai/admin-settings/claude-code/managed-settings/org-wide), then [switch to organization-wide mode](#give-groups-different-settings) to apply it to everyone.
* You can't distribute a [`managed-mcp.json`](/docs/en/managed-mcp) file through server-managed settings. Deliver the `allowedMcpServers` and `deniedMcpServers` policy keys there instead. On Claude Code v2.1.259 or later, you can also provide remote servers with [`managedMcpServers`](/docs/en/managed-mcp#provide-servers-through-managed-settings), which accepts `http` and `sse` servers only and doesn't take exclusive control the way the file does.

  Claude Code reads a `managed-mcp.json` deployed at its [system path](/docs/en/managed-mcp#exclusive-control-with-managed-mcp-json) separately from the managed settings tier, so the file still applies when server-managed settings are in effect.
* Settings restricted to OS-level policy sources, such as `policyHelper` and `wslInheritsWindowsSettings`, aren't honored. Deploy them through MDM or a system `managed-settings.json` file instead. A `policyHelper` deployed that way runs only when its source is the one selected under [precedence within the managed tier](/docs/en/managed-settings#precedence-within-the-managed-tier).
* If you replace your SCIM directory, configurations for its groups don't carry over to the new directory's groups, so [add them again](#give-groups-different-settings).

## Settings delivery

### Settings precedence

Server-managed settings and [endpoint-managed settings](/docs/en/managed-settings#delivery-mechanisms) both occupy the highest tier in the Claude Code [settings hierarchy](/docs/en/settings#settings-precedence). A key you set here takes precedence over the same key in a user's own settings files or in a `--settings` value, apart from the [exceptions to managed settings precedence](/docs/en/settings#exceptions-to-managed-settings-precedence). Users' allow rules [merge with yours](/docs/en/settings#lists-merge-instead-of-overriding). To lock the list, see [What a developer can change](/docs/en/managed-settings#what-a-developer-can-change).

Within the managed tier, server-managed settings rank above endpoint-managed settings. By default, Claude Code [selects one managed source by rank](/docs/en/managed-settings#precedence-within-the-managed-tier) and reads keys from it, apart from the [per-key exceptions](#per-key-exceptions-across-managed-sources). To apply every source, see [Compose every managed source](/docs/en/managed-settings#compose-every-managed-source).

#### When endpoint-managed settings take over

If you clear your server-managed settings to fall back to endpoint-managed settings, [cached settings](#fetch-and-caching-behavior) stay on each machine until its next successful fetch. Keys that [apply only at startup](#fetch-and-caching-behavior), such as `model`, stay in effect until developers restart Claude Code. Run `/status` to see which managed source is active.

### Per-key exceptions across managed sources

By default, Claude Code reads most keys from [one managed source](#settings-precedence). Exceptions include:

* **Cross-source lock keys**: a small set of keys, such as the sandbox allowlist locks, [listed on the managed settings page](/docs/en/managed-settings#keys-read-from-every-admin-source)
* **The `env` block**: apart from the telemetry unit and routing variables paired with a credential key, it merges per key across the admin-controlled sources. An endpoint-managed `env` entry applies whenever the server-managed configuration leaves that variable unset, or while a cached server value for it is [withheld pending server confirmation](#fetch-and-caching-behavior). Requires Claude Code v2.1.223 or later.
  * **Telemetry unit**: the `OTEL_EXPORTER_OTLP_*` exporter keys, the `OTEL_LOG_*` content-capture toggles, `OTEL_LOGS_EXPORTER`, and the beta tracing variables `ENABLE_BETA_TRACING_DETAILED` and `BETA_TRACING_ENDPOINT` follow the highest source that sets any of them as a unit. A source that delivers the `otelHeadersHelper` credential key claims the unit too, but lands these variables only when it is the selected source: a source that isn't selected but delivers the key contributes none of them and still blocks lower sources from filling them in. Either way, an exporter endpoint from one source can never pair with credentials from another.
  * **Credential-paired routing**: a source that pairs routing variables with a selected-source-only credential key, such as `apiKeyHelper` or `otelHeadersHelper`, contributes those routing variables only when it wins the slot.
* **`allowedProviders`**: a list set on the machine and a server-managed list combine as [its entry's Scope note](/docs/en/settings-reference#allowedproviders) states. Requires Claude Code v2.1.285 or later
* **Login keys**, such as [`forceLoginOrgUUID`](/docs/en/settings-reference#forceloginorguuid) and [`forceLoginGatewayUrl`](/docs/en/settings-reference#forcelogingatewayurl): see [Which managed source supplies login keys](/docs/en/managed-settings#which-managed-source-supplies-login-keys)
* **[`customHeadersHelper`](/docs/en/settings-reference#customheadershelper), [`enforceAnthropicSignIn`](/docs/en/settings-reference#enforceanthropicsignin), and [`allowedAdminConsoleOrgUUIDs`](/docs/en/settings-reference#allowedadminconsoleorguuids)**: each entry's Scope note says which sources supply the key

#### When a machine's `apiKeyHelper` isn't in effect

When your server-managed settings are the selected source, an `apiKeyHelper` in a machine's managed settings file or MDM policy isn't in effect. Claude Code then [refuses prompts](/docs/en/errors#claude-code-didnt-send-your-claude-ai-login) in a session that would use a saved claude.ai login, provided both of these hold:

* The file or policy turns on a cloud provider, or any source sets an API address other than Anthropic's
* The server-managed settings set no helper and don't name Anthropic's API address

To clear the refusal, keep the helper and its API address in effect, name Anthropic's API address in the server-managed settings, or remove the helper from the machine's policy. The refusal requires Claude Code v2.1.314 or later.

### Fetch and caching behavior

Claude Code fetches settings from Anthropic's servers at startup and polls for updates hourly during active sessions.

A client signed in through a [Claude apps gateway](#platform-availability) fetches its settings from the gateway and waits for that fetch before the session starts, so the fetch in the lists below doesn't apply to it. [Enforce fail-closed startup](#enforce-fail-closed-startup) covers what happens when that fetch fails.

> [!NOTE]
>
> On a Team or Enterprise claude.ai login saved by the CLI or the VS Code extension, Anthropic usually requires your organization's settings before a session starts. This requirement takes precedence over the launch behavior below. When it applies, a developer [can't start a session](/docs/en/errors#couldnt-load-your-organizations-settings) in cases such as these:
>
> * Their sign-in has expired, until they run `claude auth login`
> * Claude Code has neither the settings nor a recent cached copy. Check that the machine can reach `api.anthropic.com`
>
> A startup message with `before a session can start` or `Your Claude session has expired` means the requirement applies.

**First launch without cached settings:**

* When a developer signs in at startup, such as on a first run or after `/logout`, Claude Code waits up to five seconds for the fetch before it opens the session. If the settings need [security approval](#security-approval-dialogs), they apply once the developer approves.

  If the settings arrive in time and don't need approval, their allow, ask, and deny rules apply as soon as the session opens. The session doesn't use your [`model`](/docs/en/settings-reference#model) setting, and it can start in a mode other than your [`permissions.defaultMode`](/docs/en/settings-reference#permissions-defaultmode).
* A developer might start using the session while the fetch continues, before the settings load and the restrictions take effect
* If the fetch fails, a session that does start runs without server-managed settings, and endpoint-managed settings still apply. Claude Code warns in interactive sessions and in [Claude Desktop's Code tab](/docs/en/desktop) that no remote policy applies. If an endpoint-managed source sets [`forceRemoteSettingsRefresh`](#enforce-fail-closed-startup), Claude Code exits

**Subsequent launches with cached settings:**

* Cached settings apply immediately at startup, except for the cached `modelPricing` and `managedMcpServers` values; the environment variables that Claude Code withholds until the server confirms the payload; the removal, repositioning, or disabling of the [built-in guard](/docs/en/plugins/mods/admin#know-what-happens-by-default) by a cached plugin list; and, on a machine where an endpoint-managed source lists or enables plugins of its own, the [organization standing](/docs/en/plugins/mods/admin#install-your-organizations-mods) of a plugin that only a cached list enables
* A cached [`modelPricing`](/docs/en/settings-reference#modelpricing) doesn't apply until the session's fetch confirms the payload. Until then, the cost figures developers see in `/usage` and the status line are at list price
* A cached [`managedMcpServers`](/docs/en/settings-reference#managedmcpservers) block doesn't apply until the session's fetch confirms the payload. Claude Code waits up to 30 seconds for that fetch before connecting MCP servers. If the fetch fails or times out, the session starts without the organization's servers, `/status` says so, and they connect once a later fetch confirms them. See [When provided servers connect](/docs/en/managed-mcp#when-provided-servers-connect) for the full behavior, including first launch. Requires Claude Code v2.1.259 or later
* A cached [`prependPlugins`](/docs/en/settings-reference#prependplugins), [`appendPlugins`](/docs/en/settings-reference#appendplugins), or [`enabledPlugins`](/docs/en/settings-reference#enabledplugins) value can't remove the built-in guard, change its position, or turn it off until the session's fetch confirms the payload
* On a machine where an [endpoint-managed source](/docs/en/managed-settings#choose-a-delivery-mechanism) lists or enables plugins of its own, a plugin that only a cached list enables counts as [the user's](/docs/en/plugins/mods/admin#install-your-organizations-mods), not your organization's, until the fetch confirms the payload
* Claude Code fetches fresh settings in the background
* If a session's provider isn't on the cached [`allowedProviders`](/docs/en/settings-reference#allowedproviders) list, Claude Code can wait for that fetch and check again before refusing. If the fetch fails, the session is refused
* Plan for cached settings to expire 24 hours after the last successful fetch
* If the startup fetch fails before cached settings expire, Claude Code warns in interactive sessions and in the Code tab that the cached policy is in effect
* If the startup fetch fails after cached settings expire, a developer on a saved Team or Enterprise claude.ai login usually can't start a session. A session that does start can run without server-managed settings, and then the warning says that no remote policy applies. To have Claude Code exit instead, set [`forceRemoteSettingsRefresh`](#enforce-fail-closed-startup)
* Until a fetch succeeds, the values withheld at startup stay withheld

Claude Code withholds several categories of variables in the cached `env` block until the server confirms the payload for the session. This keeps a cached proxy, certificate authority, endpoint, or credential value from redirecting, intercepting, or re-authenticating the settings fetch that confirms the payload. The hardening applies only to the server-fetched settings cache: [endpoint-managed settings](/docs/en/managed-settings#delivery-mechanisms) deployed through MDM or `managed-settings.json` are unaffected. The withheld categories include:

* Proxy and TLS configuration, such as `HTTPS_PROXY`, `NODE_EXTRA_CA_CERTS`, and the mTLS client certificate variables `CLAUDE_CODE_CLIENT_CERT` and `CLAUDE_CODE_CLIENT_KEY`
* API routing and provider selection, including `ANTHROPIC_BASE_URL`, the provider selection variables such as `CLAUDE_CODE_USE_BEDROCK` and `CLAUDE_CODE_USE_VERTEX`, and the provider endpoint URLs such as `ANTHROPIC_BEDROCK_BASE_URL`
* Authentication credentials, such as `ANTHROPIC_API_KEY`, `ANTHROPIC_AUTH_TOKEN`, and `CLAUDE_CODE_OAUTH_TOKEN`
* The configuration-directory selector `CLAUDE_CONFIG_DIR`
* Credential-source and configuration-directory selectors, in Claude Code v2.1.223 or later: the Workload Identity Federation variables such as `ANTHROPIC_FEDERATION_RULE_ID` and `ANTHROPIC_IDENTITY_TOKEN`, the profile and configuration-directory selectors `ANTHROPIC_PROFILE` and `ANTHROPIC_CONFIG_DIR`, and the operating-system directory variables `HOME`, `XDG_CONFIG_HOME`, `APPDATA`, and `USERPROFILE`

To use Anthropic profiles or federation credentials in [sessions that support them](/docs/en/authentication#anthropic-profiles-and-federation-credentials), set `ANTHROPIC_PROFILE`, `ANTHROPIC_CONFIG_DIR`, or federation variables in the shell or service that starts Claude Code. Keep these variables out of server-managed and endpoint-managed `env` blocks. On a direct connection to `api.anthropic.com`, Claude Code checks for these credentials before either block applies, so it can miss values set there.

With federation, which [the settings fetch doesn't use](#platform-availability), deliver policy through endpoint-managed settings.

If the fetch needs a proxy, set `HTTPS_PROXY` in one of:

* An [endpoint-managed](/docs/en/managed-settings#delivery-mechanisms) `env` block through MDM or `managed-settings.json`. This source requires Claude Code v2.1.223 or later.
* The shell environment
* [User settings](/docs/en/settings#where-settings-live)

Set `HTTPS_PROXY` even if `ALL_PROXY` already names the proxy.

Claude Code applies most settings updates to running sessions without a restart. Some updates apply only at the next launch, including OpenTelemetry exporter configuration, the `model` key, and the removal of a variable from the `env` block.

### Invalid entries in delivered settings

When part of a payload fails schema validation, Claude Code surfaces a validation error and applies every remaining valid setting; [Invalid entries in managed settings](/docs/en/managed-settings#invalid-entries-in-managed-settings) says what it drops and which keys fall back to a stricter value. Requires Claude Code v2.1.169 or later.

Server-managed delivery adds these behaviors:

* A startup that runs on the cache at `~/.claude/remote-settings.json` treats invalid entries the way the fetch that wrote the cache did:
  * Entries that failed validation stay dropped.
  * [Keys that fail closed](/docs/en/managed-settings#keys-that-fail-closed) keep their stricter values.
  * An invalid `cleanupPeriodDays` or `desktopSessionCleanupPeriodDays` value stays in the cached copy and is never applied.
* Claude Code applies nothing from a payload and leaves the cache unchanged when all three of these are true:

  * Every setting in the payload fails validation.
  * None of them falls back to a stricter value.
  * The payload holds a key other than those two retention keys.

  The startup notice, `/status`, and `claude doctor` then report the [failed load](/docs/en/errors#remote-managed-settings-failed-to-load) with the cause `no setting in the server response could be applied as written`, and that entry says which policy the session runs on. Clients that [enforce fail-closed startup](#enforce-fail-closed-startup) exit at startup instead. If startup stops with a message that your organization requires its settings `before a session can start`, see [Claude Code couldn't load your organization's settings](/docs/en/errors#couldnt-load-your-organizations-settings).
* The [security approval dialog](#security-approval-dialogs) evaluates the salvaged payload, so a stripped invalid entry is never presented for approval and never executes.

To debug delivery issues, run `claude --debug-file <path>` and search the log for `Remote settings`. Validate a payload change with `claude doctor` on a test machine before rolling it out to the organization.

### Enforce fail-closed startup

By default, if the remote settings fetch fails at startup, the CLI continues on unexpired cached settings, with [exceptions](#fetch-and-caching-behavior). The [values Claude Code withholds](#fetch-and-caching-behavior) stay withheld until a fetch succeeds.

If the fetch fails with expired or no cached settings, a developer on a saved Team or Enterprise claude.ai login [usually can't start a session](#fetch-and-caching-behavior). A session that does start can run without server-managed settings and still applies any [endpoint-managed settings](/docs/en/managed-settings#delivery-mechanisms) on the device. To stop clients from starting on cached or absent server-managed settings, set `forceRemoteSettingsRefresh: true` in endpoint-managed settings.

Clients signed in through a [Claude apps gateway](#platform-availability) wait for the startup fetch whether or not you set this, and handle a failed fetch as follows:

* If the gateway answers an attended interactive launch with a `401` and this setting is off, the gateway has ended that sign-in. Claude Code prints [`Cloud gateway session expired — run /login to reconnect.`](/docs/en/errors#cloud-gateway-session-expired) and opens the session signed out of the gateway until the user runs `/login`.
* When the fetch fails in any other way, or in any other kind of launch except a `claude auth` subcommand, the client exits with an error.

When this setting is active in a session that fetches server-managed settings, the CLI blocks at startup until remote settings are freshly fetched. If the fetch fails, the CLI exits rather than proceeding without the policy. A session that [doesn't fetch server-managed settings](#platform-availability) starts without waiting.

To enable this, add the key to your managed settings configuration:

```json theme={null}
{
  "forceRemoteSettingsRefresh": true
}
```

You can also set this key in an [endpoint-managed](/docs/en/managed-settings#delivery-mechanisms) MDM profile or system `managed-settings.json` file to enforce fail-closed behavior on first launch, before any server payload has arrived. This flag is an exception to the [precedence rule](#settings-precedence) above: Claude Code honors it when any admin-controlled managed source sets it, even if a cached server-managed payload is also present, so it doesn't ignore an MDM-delivered value when server-managed settings exist.

Claude Code reads a server-delivered value from the cached settings. To keep the setting active without relying on the cached copy, also set the key in an endpoint-managed source.

The settings fetch also sends a `Cache-Control: no-cache` header so intermediate HTTP proxies don't serve a stale response.

Before enabling this setting, ensure your network policies allow connectivity to `api.anthropic.com`. If that endpoint is unreachable, the CLI exits at startup and users cannot start Claude Code.

The `claude auth` subcommands such as `claude auth login` are exempt from this check and from the gateway startup exit, so users can re-authenticate when expired credentials are the reason the settings fetch fails.

### Security approval dialogs

In an interactive session that can show the approval dialog, Claude Code v2.1.315 or later skips it and applies delivered settings without asking when all of these apply:

* Claude Code fetches the settings from `api.anthropic.com` with a Team or Enterprise claude.ai login saved by `/login` or `claude auth login`
* The [`forceLoginOrgUUID`](/docs/en/settings-reference#forceloginorguuid) setting in the machine's [MDM policy or managed settings file](/docs/en/managed-settings#which-managed-source-supplies-login-keys) is unset or includes the login's organization
* On v2.1.337 or later, if the machine doesn't set `forceLoginOrgUUID`, its [`allowedAdminConsoleOrgUUIDs`](/docs/en/settings-reference#allowedadminconsoleorguuids) setting is unset or includes the login's organization

In other interactive sessions that can show the dialog, Claude Code asks the user before it applies settings that need approval. That includes sessions that fetch the settings with an API key, the `CLAUDE_CODE_OAUTH_TOKEN` variable, or a [Claude apps gateway](/docs/en/claude-apps-gateway) sign-in. Where these docs say the dialog appears, they describe these sessions.

In those sessions, settings such as these need the user's approval, and Claude Code exits if the user rejects them:

* **Shell command settings**: settings that execute shell commands, such as `apiKeyHelper`, `statusLine`, and `otelHeadersHelper`
* **Sandbox binary settings**: `sandbox.bwrapPath`, `sandbox.socatPath`, and `sandbox.ripgrep`. Each of these settings points at an executable, and Claude Code runs that executable
* **Sandbox network and isolation settings**: [sandbox](/docs/en/sandboxing) settings that let the sandbox proxy read, reroute, or authenticate traffic, or that weaken the sandbox's isolation: `sandbox.network.tlsTerminate`, `sandbox.network.httpProxyPort`, `sandbox.network.socksProxyPort`, `sandbox.credentials`, `sandbox.allowAppleEvents`, `sandbox.allowNestedUserNamespaces`, `sandbox.allowNewRepositories`, `sandbox.enableWeakerNestedSandbox`, `sandbox.enableWeakerNetworkIsolation`, `sandbox.filesystem.disabled`, `sandbox.network.allowAllUnixSockets`, `sandbox.network.allowUnixSockets`, and `sandbox.network.allowMachLookup`. A `sandbox.credentials` block that contains only `deny` rules or `"preset": "standard"` doesn't need approval, since it restricts the sandbox without giving the proxy a credential
* **Custom environment variables**: delivered `env` variables that require the user's approval, such as proxy and base-URL variables; see [Environment variables and the approval dialog](#environment-variables-and-the-approval-dialog)
* **Hook configurations**: any hook definition

A managed CLAUDE.md delivered through the [`claudeMd`](/docs/en/settings-reference#claudemd) key doesn't require approval, because it's instruction text for Claude rather than a command Claude Code runs. Claude Code still checks [permissions](/docs/en/permissions) for the tools Claude uses while following those instructions. Before v2.1.260, a `claudeMd` value required approval too.

If you see `Your organization may apply global configuration to Claude Code`, keep working: it's a notice for Team and Enterprise users.

#### Approval memory

Claude Code records your approval in your configuration directory, `~/.claude` unless you set [`CLAUDE_CONFIG_DIR`](/docs/en/env-vars). What it records depends on the credential the settings fetch uses:

* **A claude.ai login saved by `/login` or `claude auth login`, or the [keyless Console sign-in](/docs/en/authentication#sign-in-without-an-api-key)**: one approval per organization, held by the account that approved most recently. In a session where Claude Code [asks for approval](#security-approval-dialogs), the dialog appears again when the settings that require approval change or another account signs in to that organization.
* **A [Claude apps gateway](/docs/en/claude-apps-gateway) sign-in**: one approval per gateway.

  The dialog appears again when the settings that require approval change, you sign in to a different gateway, or you accept a new certificate for the same gateway.

  Claude Code saves no approval for a loopback development gateway reached over plain HTTP, so the dialog appears again after each sign-in.
* **Any other credential**, such as an API key or `CLAUDE_CODE_OAUTH_TOKEN`: one approval for the delivered settings, kept with the cached copy of the settings in that configuration directory. Claude Code shows the dialog again when the settings that require approval change, and after you run `/logout` or `claude auth logout`, either of which deletes the cached copy.

An approval for `sandbox.credentials` or `sandbox.network.tlsTerminate` also covers the [`sandbox.network.allowedDomains`](/docs/en/settings-reference#sandbox-network-alloweddomains) entries in those same delivered settings, because both settings act on that allowlist. The dialog appears again when your administrator adds or removes one of those entries, even though `sandbox.network.allowedDomains` doesn't require approval on its own.

#### When you can't answer the approval dialog

These examples show what happens to settings that need approval when you can't answer the dialog:

* **An interactive session that can't show the dialog**: Claude Code doesn't apply the delivered settings and keeps the last-approved settings. The dialog appears in the next session that can show it.
* **`claude install` or `claude update`**: Claude Code doesn't show the dialog during either command. The command runs with the last-approved settings, and the dialog appears in your next interactive session. If Claude Code waits for the settings fetch at startup, such as with [`forceRemoteSettingsRefresh`](#enforce-fail-closed-startup) set or on a [Claude apps gateway](/docs/en/claude-apps-gateway) deployment, it shows the dialog during the command instead, and an install run from a pipe fails; see [`Raw mode is not supported` during install](/docs/en/troubleshoot-install#raw-mode-is-not-supported-during-install). Before v2.1.246, Claude Code tried to show the dialog during these commands too.
* **A `claude plugin` command that prints to a terminal but can't read from the keyboard**: when Claude Code doesn't wait for the settings fetch at startup, the command doesn't apply the delivered settings. Without [cached settings](#fetch-and-caching-behavior), a command that changes your plugins or marketplaces [stops with an error](/docs/en/errors#managed-settings-need-your-approval). With cached settings, it runs with the last-approved settings. The dialog appears when you next run `claude` in a terminal.

  The command can't read from the keyboard when you pipe or redirect its input on Windows, or on macOS and Linux when it also can't open `/dev/tty`. If you pipe or redirect its output too, the command counts as a non-interactive run.
* **An error closes the dialog before you answer**: Claude Code doesn't apply the delivered settings and keeps the last-approved settings. It shows the dialog again in the next session that can show it.
* **A non-interactive run**, such as `claude -p`, an Agent SDK session, or a session in the VS Code extension's chat panel or the desktop app's Code tab: Claude Code can't show the dialog. Settings that would require approval usually apply for that run if a gateway sent them, or if the organization that sent them meets the [`forceLoginOrgUUID` and `allowedAdminConsoleOrgUUIDs` conditions](#security-approval-dialogs).

  Claude Code doesn't record the settings as approved. It usually doesn't [cache them](#fetch-and-caching-behavior), so the next run has to fetch them again.

#### Environment variables and the approval dialog

Claude Code applies some delivered `env` variables without showing the user the approval dialog, including:

* Feature and command toggles
* Model selection and behavior settings, such as `ANTHROPIC_MODEL`, `DISABLE_PROMPT_CACHING`, and `CLAUDE_CODE_EFFORT_LEVEL`
* Context window and compaction settings, such as `DISABLE_AUTO_COMPACT`, but not `CLAUDE_CODE_DISABLE_1M_CONTEXT`
* Terminal UI and accessibility options
* Numeric limits, budgets, and timeouts

Other delivered variables can require the user's approval before they take effect. For example, in sessions where Claude Code asks for approval, it asks about these variables at any non-empty value:

* A proxy or base-URL variable
* `OTEL_EXPORTER_OTLP_ENDPOINT`
* `CLAUDE_CODE_DISABLE_1M_CONTEXT`

When a delivered variable needs approval, the dialog names it, so the user sees exactly what the policy is asking to set.

Claude Code decides whether four privacy toggles need approval by the delivered value rather than by the variable name: `CLAUDE_CODE_DISABLE_NONESSENTIAL_TRAFFIC`, `DISABLE_ERROR_REPORTING`, `DISABLE_TELEMETRY`, and `DO_NOT_TRACK`. A truthy value such as `1` or `true` only turns tracking, reporting, or other nonessential traffic off, so Claude Code applies it without asking the user. For any other non-empty value, Claude Code shows the dialog.

Claude Code also decides whether [`API_FORCE_IDLE_TIMEOUT`](/docs/en/env-vars) needs approval by the delivered value: a truthy value only turns the [body idle timeout](/docs/en/network-config#streaming-idle-watchdogs) on, so Claude Code applies it without asking the user. For any other non-empty value, Claude Code shows the dialog. Before v2.1.248, any non-empty value triggered the dialog.

Whether [`ANTHROPIC_CUSTOM_HEADERS`](/docs/en/env-vars#variables) needs approval also depends on the delivered value. Headers that only tag requests, such as `Accept-Language`, apply without the dialog. A line that names a credential, an org or tenant selector, a routing or host override, or an API-behavior header, such as `Authorization`, `X-Api-Key`, `Host`, `anthropic-beta`, or the `X-Amzn-Bedrock-*` headers, requires approval. A line also requires approval when its name isn't a valid HTTP header token or its value contains a character an HTTP header can't carry. The check matches words inside the header name, so `X-Client-Version`, which contains `client` and `version`, requires approval too. Before v2.1.251, any `ANTHROPIC_CUSTOM_HEADERS` value applied without it.

A falsy value such as `0` or `false` for [`ENABLE_BETA_TRACING_DETAILED`](/docs/en/env-vars#variables) or [`OTEL_LOG_RAW_API_BODIES`](/docs/en/env-vars#variables) applies without the dialog, because it only turns detailed tracing or raw API body capture off. Any other non-empty value for either variable requires approval.

## Platform availability

Server-managed settings require a connection to `api.anthropic.com`. Delivery also requires one of these credentials:

* A Team or Enterprise OAuth login
* An OAuth token supplied through `CLAUDE_CODE_OAUTH_TOKEN`
* A directly configured API key
* A `user_oauth` [Anthropic profile](/docs/en/authentication#anthropic-profiles-and-federation-credentials), unless the profile sets a `base_url` other than the Anthropic API. Requires Claude Code v2.1.257 or later.

Neither keys returned by an [`apiKeyHelper`](/docs/en/settings-reference#apikeyhelper) script nor [Workload Identity Federation](https://platform.claude.com/docs/en/manage-claude/workload-identity-federation) credentials trigger the settings fetch. If you set your provider or gateway in the Enterprise Admin Console, see [when console settings apply](https://claude.com/docs/third-party/claude-desktop/admin-console-claude-code#which-settings-take-priority).

A session receives the managed settings of the organization that owns the credential it authenticates with. An API key from the [Claude Console](https://platform.claude.com) belongs to the Console organization it was created in, which is a separate organization from your claude.ai Team or Enterprise organization. Settings you configure in claude.ai Admin Settings therefore don't reach a session that authenticates with that key, such as a CI job that uses your company's Console API key. To apply them to that job, use one of these options. The OAuth token option doesn't apply to a job that runs with [`--bare`](/docs/en/headless#start-faster-with-bare-mode), because bare mode doesn't read `CLAUDE_CODE_OAUTH_TOKEN`.

* **OAuth token**: generate a token with [`claude setup-token`](/docs/en/authentication#generate-a-long-lived-token), authorize it for your Team or Enterprise organization, and set it as `CLAUDE_CODE_OAUTH_TOKEN` in the job's environment. Remove any credential that [takes precedence](/docs/en/authentication#authentication-precedence) over the token from that environment, such as `ANTHROPIC_API_KEY`.
* **Endpoint-managed settings**: deploy a [managed settings file](/docs/en/managed-settings#delivery-mechanisms) to the machine that runs the job.

A session that uses an [organization service key](/docs/en/model-config#organization-model-restrictions), which isn't tied to a member, doesn't receive server-managed settings. For example, [Claude Tag sessions](/docs/en/managed-settings#where-and-when-a-policy-applies) in Slack channels don't receive them.

In a [Cowork](https://claude.com/docs/cowork/overview) session on the user's machine, Claude Code doesn't fetch server-managed settings from the claude.ai admin console. [Where and when a policy applies](/docs/en/managed-settings#where-and-when-a-policy-applies) covers which policy reaches local and remote Cowork sessions. claude.ai still applies your [`strictKnownMarketplaces`](/docs/en/settings-reference#strictknownmarketplaces) and [`blockedMarketplaces`](/docs/en/settings-reference#blockedmarketplaces) lists itself when a Cowork user adds a marketplace from a git repository on claude.ai or from Cowork's **Customize** or **Plugins** page. [How restrictions work](/docs/en/plugins/org#restrict-what-users-can-install) describes that check.

If you set [`browserExternalPageTools`](/docs/en/settings-reference#browserexternalpagetools) or [`disableBrowserExternalNavigation`](/docs/en/settings-reference#disablebrowserexternalnavigation) in server-managed settings, you also [restrict the desktop app's built-in browser in Cowork and chat](/docs/en/desktop#external-browsing-settings-also-apply-to-cowork-and-chat), because the desktop app reads these two keys itself.

If you export a `CLAUDE_CODE_USE_*` provider variable or a non-default `ANTHROPIC_BASE_URL` in your shell, Claude Code skips the settings fetch for your sessions. [`claude doctor` and `/status` report the skipped fetch and its cause](#verify-settings-delivery).

You can't clear the export with a server-managed `env` block, because the block arrives through the fetch that the export prevents. An [endpoint-managed settings](/docs/en/managed-settings#delivery-mechanisms) `env` block doesn't restore the fetch either: Claude Code checks eligibility before it applies managed `env` blocks, so the endpoint-managed value changes the session's provider selection but the fetch stays skipped.

To restore server-managed delivery, remove the export from your shell, or set the variable to `""` in your user settings `env` block, which applies before the eligibility check. To enforce policy without relying on users to change their shells, deliver the settings through the endpoint-managed channel instead.

For Amazon Bedrock, Google Cloud's Agent Platform, Microsoft Foundry, and [Claude Platform on AWS](/docs/en/claude-platform-on-aws) deployments, a self-hosted [Claude apps gateway](/docs/en/claude-apps-gateway) provides the equivalent remote managed-settings delivery: gateway-signed-in clients fetch managed settings from the gateway instead of `api.anthropic.com`. The failure semantics differ at startup: a gateway client that can't reach the gateway exits with an error instead of falling back to cached settings, while the hourly background refresh is fail-open on both channels.

## Audit logging

Audit log events for settings changes are available through the compliance API or audit log export. Contact your Anthropic account team for access.

Audit events include the type of action performed, the account and device that performed the action, and references to the previous and new values.

## Security considerations

Server-managed settings provide centralized policy enforcement, but they operate as a client-side control, not a security boundary. On unmanaged devices, a user doesn't need admin or sudo access to bypass them.

| Scenario | Behavior |
| :- | :- |
| User edits the cached settings file | A tampered file can apply at startup, except for the [values Claude Code withholds](#fetch-and-caching-behavior) until the server confirms the payload |
| User deletes the cached settings file | [First-launch behavior](#fetch-and-caching-behavior) occurs |
| User runs a modified Claude Code binary | A user who can run a modified client can bypass any client-side control |
| User runs an older Claude Code version | Versions that predate server-managed settings don't fetch or apply them |
| API is unavailable | Unexpired cached settings apply, with [exceptions](#fetch-and-caching-behavior). With expired or missing cached settings, a session on a saved Team or Enterprise claude.ai login [usually can't start](#fetch-and-caching-behavior). A session that does start can run without server-managed settings until a fetch succeeds. With `forceRemoteSettingsRefresh: true` or a [Claude apps gateway](#platform-availability) sign-in, the CLI exits at startup even with a cached copy, except for [`claude auth` subcommands](#enforce-fail-closed-startup) |
| User authenticates with a different organization | Settings are not delivered for accounts outside the managed organization, including a session that authenticates with a [Console API key](#platform-availability) |
| User works in a repository whose `.claude/settings.json` sets `ANTHROPIC_API_KEY` in its `env` block to an API key from a [Console organization](#platform-availability) | The session can stop applying the server-managed settings it had, because the key doesn't receive your organization's settings. To have Claude Code refuse sessions that use `ANTHROPIC_API_KEY` when they start, deploy `forceLoginOrgUUID` or `forceLoginMethod` through device management as [Restrict login to your organization](/docs/en/authentication#restrict-login-to-your-organization) describes |
| User configures a [third-party model provider](#platform-availability) | Server-managed settings are bypassed. This includes setting `CLAUDE_CODE_USE_BEDROCK`, `CLAUDE_CODE_USE_MANTLE`, `CLAUDE_CODE_USE_VERTEX`, `CLAUDE_CODE_USE_FOUNDRY`, `CLAUDE_CODE_USE_ANTHROPIC_AWS`, or a non-default `ANTHROPIC_BASE_URL` |
| Network traffic is intercepted or redirected | Disabled TLS validation or intercepted traffic can alter the settings the client receives |

To log edits to local settings files, including `managed-settings.json`, use [`ConfigChange` hooks](/docs/en/hooks#configchange). Claude Code doesn't run them when server-managed settings arrive or refresh, or when an MDM profile or registry policy changes, and a hook can't block a `policy_settings` change.

To restrict which organizations your users can access with credentials the client supplies, see [Enforce network-level access control with Tenant Restrictions](https://support.claude.com/en/articles/13198485-enforce-network-level-access-control-with-tenant-restrictions) in the Claude Help Center. For stronger enforcement guarantees, use [endpoint-managed settings](/docs/en/managed-settings#delivery-mechanisms) on devices enrolled in an MDM solution.

> [!WARNING]
>
> When you remove a secret from a server-managed configuration, the secret stays in that configuration's earlier versions. Rotate it as well.

## See also

Related pages for managing Claude Code configuration:

* [All settings](/docs/en/settings-reference): every settings key
* [Endpoint-managed settings](/docs/en/managed-settings#delivery-mechanisms): managed settings deployed to devices by IT
* [Authentication](/docs/en/authentication): set up user access to Claude Code
* [Security](/docs/en/security): security safeguards and best practices