# Settings files and precedence
Source: https://code.claude.com/docs/en/settings

Change Claude Code settings, pick the scope a key belongs in, verify the change, and learn which value Claude Code uses when a key is set in several places.

Settings are the JSON keys that change how Claude Code behaves: which model it starts with, what it can run without asking, which files it can't read, how it looks in your terminal, and what your organization enforces.

> [!TIP]
>
> To look up a specific key, go to [All settings](/docs/en/settings-reference), which lists every key with the file you set it in, its default, and an example.

Claude Code reads settings from JSON settings files such as `~/.claude/settings.json`. It looks for them in a few locations, and [the file it reads a setting from decides who the setting applies to](#settings-files-and-who-they-affect). This page covers those files: which one to put a setting in, how to change a setting and confirm it applied, and which value Claude Code uses when the same key is set in more than one file. [Configure permissions](/docs/en/permissions) covers what Claude Code can run without asking and how to write `allow`, `ask`, and `deny` rules.

> [!NOTE]
>
> This page covers Claude Code running on your machine: the terminal, the [VS Code](/docs/en/vs-code) and [JetBrains](/docs/en/jetbrains) extensions, and the [desktop app](/docs/en/desktop), which all read the same settings files. A [cloud session](/docs/en/claude-code-on-the-web) runs on a different machine and reads only some of them; see [Settings in cloud sessions](#settings-in-cloud-sessions).

## Settings files and who they affect

Claude Code reads settings from four files, and an organization can also deliver managed settings from the claude.ai console. Each source has a scope: the set of people and projects a setting saved in it applies to, whether that's only you, everyone in a project, or everyone in your organization.

| Scope | File | Who it affects | Use it for |
| :- | :- | :- | :- |
| User | `~/.claude/settings.json` | You, in every project on this machine | Personal preferences: theme, editor mode, default model, your own permission rules |
| Shared project | `.claude/settings.json` | Everyone working in the folder that contains it. In a git repository, commit it so teammates get it | Team permissions, hooks, plugins, and the environment variables the project needs |
| Project local | `.claude/settings.local.json` | You, in this one project only. Claude Code keeps it out of git when it creates the file; if you create it by hand, add it to `.gitignore` yourself | Personal overrides for one project, and testing before you share |
| Managed | `managed-settings.json` and other [managed sources](/docs/en/managed-settings#delivery-mechanisms) | Everyone your organization deploys it to; [Settings precedence](#settings-precedence) says what can override it | Security policy and compliance requirements |

In the File column, `~/.claude` is the `.claude` folder in your home directory, and a bare `.claude` is the `.claude` folder inside your project.

### Compare the scope of each settings file

Suppose you have three projects on your machine, `website/`, `api/`, and `acme-app/`, a teammate has their own clone of `acme-app/`, and you start a [cloud session](#settings-in-cloud-sessions) on `acme-app/`.

The graphic below shows which of those folders a setting applies in when you start Claude Code from them. Click a settings file to see the folders it reaches.

Settings file

Your machine

A teammate’s machine

A cloud session

* **`~/.claude/settings.json`**: every project on your machine, and nothing on your teammate's or in the cloud session
* **`acme-app/.claude/settings.json`**: your `acme-app/`. It reaches your teammate's clone and the cloud session only if you commit the file to version control; until you do, it's a file on your disk like any other and nobody else has it
* **`acme-app/.claude/settings.local.json`**: your `acme-app/` only. Claude Code adds it to your global git excludes the first time it writes the file, so it stays out of your commits; if you create the file by hand, [add it to `.gitignore` yourself](#keep-personal-settings-out-of-a-repository)
* **Managed settings**, whether a `managed-settings.json` file, an MDM policy, or [server-managed settings](/docs/en/server-managed-settings) from the claude.ai console: every project on every machine your organization deploys it to, or that you sign in to with your organization account. Only server-managed settings reach the cloud session

### Find or create your settings files

Installing Claude Code doesn't create any settings file. If your machine or project already has one, it came from one of these sources:

* **Managed**: your organization deploys it. You don't create or edit it.
* **Shared project**: a project that already uses Claude Code may have one committed. If not, create it at `.claude/settings.json` in the project folder.
* **User** and **Project local**: create them yourself, or let Claude Code create them. It writes `~/.claude/settings.json` when you save a user setting, such as the theme. It writes `.claude/settings.local.json` when you give a standing approval on a permission prompt, such as "Yes, and don't ask again" for a Bash command.

> [!NOTE]
>
> On Windows, `~/.claude` means `%USERPROFILE%\.claude`. To keep the home-directory files somewhere else, set [`CLAUDE_CONFIG_DIR`](/docs/en/env-vars); Claude Code then stores your settings, session history, and plugins there instead.

Claude Code also keeps a fifth file, [`~/.claude.json`](/docs/en/claude-directory#ce-claude-json), that it writes for itself; you don't need to edit it. It holds your account details, [MCP server](/docs/en/mcp) configurations, per-project state such as trust decisions, and the [global config keys](/docs/en/settings-reference#global-config-settings) that `/config` writes for you.

### Share settings with your team

Commit `.claude/settings.json` so everyone who clones the repository gets the same permissions, hooks, and plugin settings. Each teammate can still override it for themselves in their own `.claude/settings.local.json`, so personal exceptions don't need a commit. For a complete team file, see [a team's shared settings](/docs/en/settings-example#a-teams-shared-settings).

Some of what you commit waits until each teammate [trusts the folder](/docs/en/permissions#project-allow-rules-and-workspace-trust), and a few keys never take effect from a repository file; [Troubleshoot a setting that doesn't apply](#common-cases) covers both.

### Keep personal settings out of a repository

To change a setting for yourself in one project, save it in `.claude/settings.local.json` inside the project. Claude Code applies that file over the committed `.claude/settings.json`, so if the committed file sets `"model": "claude-sonnet-5"` and you want Opus, put `"model": "claude-opus-5-5"` in your local file and only your sessions change.

Claude Code also writes to this file, keeps it out of your commits, and applies its allow rules without the trust step:

* **Claude Code writes it too.** When Claude asks permission to run a Bash command and you choose "Yes, and don't ask again", Claude Code saves that [permission approval](/docs/en/permissions#permission-system) here as an `allow` rule.
* **You don't need to gitignore it yourself, unless you created it by hand.** The first time Claude Code writes the file in a git repository that doesn't already ignore it, it adds `**/.claude/settings.local.json` to your global git excludes file, so the file stays out of your commits in every repository. That file is `core.excludesFile` when your global git config sets it to an absolute or `~`-prefixed path; otherwise it's `$XDG_CONFIG_HOME/git/ignore`, or `~/.config/git/ignore` when `XDG_CONFIG_HOME` is unset. If you created the file by hand and Claude Code hasn't written to it yet, add it to `.gitignore` yourself.
* **Its allow rules don't wait for trust while the file stays untracked.** Because the file is yours and not the repository's, Claude Code applies its `allow` rules without the [workspace trust](/docs/en/permissions#project-allow-rules-and-workspace-trust) step it requires for the committed file. If the file is tracked by git, the trust step applies to it too; see [When your local settings file needs trust](/docs/en/permissions#when-your-local-settings-file-needs-trust).

#### Where Claude Code keeps the local file in a git repository

When Claude asks permission to run a Bash command and you choose "Yes, and don't ask again", Claude Code saves that approval as an `allow` rule in `.claude/settings.local.json`. If you start Claude Code in a subdirectory of a git repository, it reads and writes that file at the repository root and applies the approval across the whole repository. In a [worktree](/docs/en/worktrees), it uses the file at the main checkout's root.

Two rules qualify the root location:

* **When the file stays with `.claude/settings.json` instead**: outside a git repository, when the repository root is your home directory, on Windows, or when the repository root or its `.git` or `.claude` entry isn't owned by your user.
* **Paths in the file don't anchor at the repository root**: a permission rule that starts with `/` or a relative sandbox path [anchors at the session's primary working directory](/docs/en/permissions#read-and-edit) instead.

If you can't find a permission rule in the file at the repository root, check for a second `.claude/settings.local.json` in the directory where you started Claude Code. Versions before v2.1.211 saved the file there, and its rules can still apply. For most single-value keys that both files set, such as `model`, the root file's value applies.

The Agent SDK's [`resolveSettings()`](/docs/en/agent-sdk/typescript#resolvesettings) helper reads the file from the starting directory.

Claude Code reads the shared `.claude/settings.json` from the session's [primary working directory](/docs/en/permissions#working-directories), so to use a file committed at the repository root, start Claude Code there. After you [move the session with `/cd`](/docs/en/permissions#move-the-session-to-another-directory), Claude Code reads both project files from the new directory instead, placing the local file by the same rules. Reading them from the directory you moved to requires Claude Code v2.1.246 or later. For a worktree session that you start from the desktop app, see [What worktrees share with the main checkout](/docs/en/worktrees#what-worktrees-share-with-the-main-checkout).

### Check what your organization enforces

If your organization manages Claude Code, some settings are decided for you and nothing you put in your own files changes them. To see which, run `/status`: the `Setting sources` line names the managed source that applies to you. [What a developer can change](/docs/en/managed-settings#what-a-developer-can-change) covers local admin rights and tools other than Claude Code.

Managed settings reach you through the [delivery mechanisms](/docs/en/managed-settings#delivery-mechanisms) on the managed settings page, most commonly:

* [Server-managed settings](/docs/en/server-managed-settings), which Claude Code fetches from the claude.ai admin console or a self-hosted [Claude apps gateway](/docs/en/claude-apps-gateway)
* MDM or OS-level policies, and `managed-settings.json` files in a system directory
* An embedding host such as Claude Desktop, through the SDK `managedSettings` option; see [Control policy from an embedding host](/docs/en/managed-settings#parent-settings-from-embedding-hosts)

In a [Cowork](https://claude.com/docs/cowork/overview) session that runs on your machine in the Claude Desktop app, Claude Code doesn't fetch server-managed settings from the claude.ai admin console, and it reads policy deployed to your device unless your organization's Claude Desktop configuration sets `requireCoworkFullVmSandbox`. [Where and when a policy applies](/docs/en/managed-settings#where-and-when-a-policy-applies) covers Cowork and cloud sessions.

If you're the administrator, [Set up Claude Code for your organization](/docs/en/admin-setup) walks through choosing what to enforce, and [Deploy managed settings](/docs/en/managed-settings) covers delivery and how to confirm a policy is in force. For the warning the managed settings editor in the claude.ai admin console can show, see [Configure server-managed settings](/docs/en/server-managed-settings#configure-server-managed-settings).

## Change a setting

You can change a setting from the `/config` menu, by editing a settings file, or for one session from the command line.

Claude Code's system prompt isn't published. To give Claude standing instructions, use [`CLAUDE.md` files](/docs/en/memory) or the `--append-system-prompt` flag.

### Use the /config menu

Run `/config` inside Claude Code and open the **Config** tab. It lists a short set of personal options such as theme, editor mode, and verbose output, not every settings key. Select an option to change it; Claude Code saves it for you:

* **Most options**: `~/.claude/settings.json`
* **Output style**: `.claude/settings.local.json`
* **The [global config options](/docs/en/settings-reference#global-config-settings)**: `~/.claude.json`

To set one option without the menu, pass `key=value`, such as `/config verbose=true`.

> [!NOTE]
>
> `/config` is part of the terminal interface. The [VS Code](/docs/en/vs-code) chat panel and the [desktop app](/docs/en/desktop) don't open it; change settings there by editing a settings file or through those apps' own settings.

### Edit a settings file

Open the settings file for the scope you want in your editor and add or change a key. Settings files are strict JSON: a `//` comment or a trailing comma is a syntax error, and Claude Code reports the file as a [Settings Error](#fix-a-broken-settings-file) at the next start. For example, to let Claude Code run your lint and test commands without asking and stop it reading `.env` files, add this to `~/.claude/settings.json`:

```json ~/.claude/settings.json theme={null}
{
  "$schema": "https://json.schemastore.org/claude-code-settings.json",
  "permissions": {
    "allow": [
      "Bash(npm run lint)",
      "Bash(npm run test *)"
    ],
    "deny": [
      "Read(./.env)",
      "Read(./.env.*)"
    ]
  }
}
```

Each entry under `permissions` is a rule that names a tool and what it may do; [Configure permissions](/docs/en/permissions) explains the syntax. The `$schema` line points to the [published JSON schema](https://json.schemastore.org/claude-code-settings.json) for Claude Code settings, which gives you autocomplete and inline validation in VS Code, Cursor, and any other editor that supports JSON schema. The schema can lag behind the newest CLI releases, so a validation warning on a recently documented key doesn't mean your configuration is invalid.

After you save, run `/status` inside Claude Code to confirm the file loaded; [Confirm what loaded](#check-what-loaded) says what the `Setting sources` line shows and how a broken file is reported.

For a complete personal file, team file, and organization file, each shown with a comment on every key it sets, see the [example settings files](/docs/en/settings-example).

### Change a setting for one session

To try a value without saving it, set it when you start Claude Code. You have three ways to do it:

* **`--settings`**: pass a key as JSON, inline or as a path to a file. Claude Code applies it above your user, project, and local files and below managed settings. With `--settings`, you can't set [`Managed` or `Global config`](/docs/en/settings-reference#scopes) keys or some user settings keys, such as [`prependPlugins`](/docs/en/settings-reference#prependplugins).
* **A flag for that key**: some keys have their own flag, such as `--model` for `model` and `--effort` for `effortLevel` and `modelSettings`.
* **An environment variable**: export the key's paired variable before you run `claude`, such as `ANTHROPIC_MODEL` for `model`.

Commands you run inside a session mostly save your choice: when you change a setting in `/config`, Claude Code writes it to your settings files, and `/model` saves the value as your default for new sessions.

To switch the model for this session only, run `/model` and press `s` on the model's row. To check which `/effort` choices Claude Code saves as your default, see [Adjust effort level](/docs/en/model-config#adjust-effort-level).

This example uses the `--settings` flag to start one session on Opus without changing your default:

```bash theme={null}
claude --settings '{"model": "claude-opus-5-5"}'
```

### When edits take effect

Claude Code watches your settings files and reloads them when they change, so it applies most edits to the running session without a restart, including edits to `permissions`, `hooks`, and credential helpers such as `apiKeyHelper`. Claude Code also loads a settings file you create mid-session if its folder existed when the session started. For the project's `.claude/` folder, it loads the file even when you create the folder in the same session.

The reload covers user, project, local, and managed settings. Claude Code runs the [`ConfigChange` hook](/docs/en/hooks#configchange) for direct edits to settings files, not for managed settings that arrive from MDM or the claude.ai console. Managed settings that arrive through MDM or from the claude.ai console reach a running session on a schedule rather than on save; the [delivery table](/docs/en/managed-settings#choose-a-delivery-mechanism) gives it per source.

Claude Code reads some keys only once, at session start, so an edit to one of them doesn't reach the running session. Admin-side keys that also wait for a restart, such as `requiredMinimumVersion`, are listed under [where and when a policy applies](/docs/en/managed-settings#where-and-when-a-policy-applies). The ones you're most likely to edit mid-session:

* [`model`](/docs/en/settings-reference#model): use [`/model`](/docs/en/model-config#setting-your-model) to switch mid-session. Each model has its own prompt cache, so the first request after a switch re-reads the whole conversation uncached; see [Switching models](/docs/en/prompt-caching#switching-models)
* [`effortLevel`](/docs/en/settings-reference#effortlevel) and [`modelSettings`](/docs/en/settings-reference#modelsettings): use [`/effort`](/docs/en/model-config#adjust-effort-level) to change effort mid-session

If you remove [`permissions.blockReadsOutsideWorkingDirectories`](/docs/en/settings-reference#permissions-blockreadsoutsideworkingdirectories) mid-session, the file tools keep the block in the running session. To lift it, remove the key from every settings file that sets it, then restart each running session.

### Confirm what loaded

Run `/status` inside Claude Code to see which settings sources are active. The **Status** tab includes a `Setting sources` line that lists the sources in use, such as `User settings` or `Project local settings`, and skips empty files. Settings you pass with the `--settings` flag show as `Command line arguments`.

When [managed settings](/docs/en/admin-setup#decide-how-settings-reach-devices) are in effect, the managed settings entry shows in parentheses how they reached your machine.

To list settings entries Claude Code rejected, run [`claude doctor`](/docs/en/debug-your-config).

### Fix a broken settings file

Claude Code reports broken JSON and some invalid values at the start of an interactive session:

* **Settings Error**: a user, project, or local file has invalid JSON or a value the schema rejects. At the start of an interactive session Claude Code shows a dialog that lets you fix the file with Claude's help, exit, or continue without the broken settings.
* **Settings Warning**: only individual entries fail, such as a malformed permission rule or an unknown hook event name. Claude Code skips those values and keeps the rest of the file in effect.
* **Managed settings**: Claude Code keeps enforcing the rest of the file. [Invalid entries in managed settings](/docs/en/managed-settings#invalid-entries-in-managed-settings) says what it drops and which keys fall back to a stricter value until you fix them. For a managed settings document that isn't valid JSON, see [Managed settings document could not be parsed](/docs/en/errors#managed-settings-document-could-not-be-parsed).
* **Configuration error**: [`~/.claude.json`](/docs/en/claude-directory#ce-claude-json) can't be parsed. Claude Code copies the broken file to `~/.claude/backups/.claude.json.corrupted.<timestamp>`.

  * **Interactive session**: Claude Code asks whether to exit and fix the file, reset to the default configuration, or restore a backup if it finds a usable one.
  * **`claude -p`**: Claude Code [exits by default](/docs/en/errors#configuration-error-in-claude-json).
  * **Blank file with no backup to restore**: Claude Code starts with default settings.

  To restore an earlier copy, see [Configuration error in \~/.claude.json](/docs/en/errors#configuration-error-in-claude-json).

After you continue, run `/status` to see the affected files and `claude doctor` for the details of each error.

#### Broken settings in a `-p` run

A `-p` run shows no dialog. Unless [a managed settings document can't be parsed](/docs/en/errors#managed-settings-document-could-not-be-parsed), Claude Code skips a broken user, project, or local file or its broken values and continues with the rest.

With the default `text` [output format](/docs/en/headless#get-structured-output), stderr lists what didn't load or was skipped:

```text theme={null}
These settings did not load, so nothing in them is in effect, including hooks, permission rules and sandbox settings, though environment variables they already set can stay:
  /home/you/.claude/settings.json (cleanupPeriodDays): Expected number, but received string
These settings entries were skipped; the rest of each source is in effect:
  /home/you/app/.claude/settings.json (permissions.allow): Invalid permission rule "Bash(ls) x" was skipped: Malformed Tool(content) rule. Rules take the form Tool or Tool(content) and must end at the closing ")"; parentheses inside the content are literal
Fix each problem listed, then start Claude Code again. For settings sent with applyFlagSettings, shown as SDK inline settings, send them again instead.
```

After a `-p` run that ignores a setting, run `claude doctor` from your terminal to see what it dropped.

## Settings precedence

When the same key appears in more than one place, Claude Code uses the value from the highest level that sets it. The stack below shows the levels, highest on top; a key at a higher level overrides the same key anywhere below it.

Settings precedence, highest first: managed settings, command line, project local, shared project, user. A key set at a higher level overrides the same key set lower down.

In order, highest precedence first:

1. **Managed settings**: what your organization deploys through a `managed-settings.json` file, an MDM policy, or [server-managed settings](/docs/en/server-managed-settings). Nothing in your own settings files or `--settings` overrides a managed key. For the managed keys a flag such as `--model` can change for one session, see [What a developer can change](/docs/en/managed-settings#what-a-developer-can-change).
2. **Command line**: JSON you pass with `--settings <file-or-json>`, for one session only. See [Change a setting for one session](#change-a-setting-for-one-session).
3. **Project local settings** (`.claude/settings.local.json`): your personal settings for this project.
4. **Shared project settings** (`.claude/settings.json`): settings checked into source control.
5. **User settings** (`~/.claude/settings.json`): your personal settings for every project.

Environment variables aren't a level in this stack. When a behavior has both a shell variable and a settings key, which one applies is decided per pair, not by level: `ANTHROPIC_MODEL` exported in your shell applies over the `model` key from any file, while `ANTHROPIC_DEFAULT_MODEL` applies only when no file sets `model`. The [environment variables reference](/docs/en/env-vars#precedence) says which keys have a pair and which one Claude Code reads first. An `env` block inside a settings file is an ordinary key and follows the levels above.

For a few security-sensitive keys, Claude Code honors a stricter value from a lower level over a managed value. See [Exceptions to managed settings precedence](#exceptions-to-managed-settings-precedence).

### Lists merge instead of overriding

When you set the same list key, such as `permissions.allow`, in more than one file, Claude Code combines the lists instead of picking one, so each file can add entries without removing another file's. Four keys that hold model lists or per-model entries follow their own rules:

* [`fallbackModel`](/docs/en/settings-reference#fallbackmodel) is an ordered chain where position carries meaning, so Claude Code takes the whole value from the highest-precedence file that defines it.
* [`modelPicker`](/docs/en/settings-reference#modelpicker) holds one ordered list of rows plus a replace flag, so Claude Code never merges rows from two sources. It takes the whole value from the highest of managed settings, `--settings`, and user settings that defines it, and ignores the key in project and local settings. Requires Claude Code v2.1.242 or later.
* [`availableModels`](/docs/en/settings-reference#availablemodels): when the [managed settings that apply](/docs/en/managed-settings#how-claude-code-combines-managed-sources) define this list, Claude Code ignores entries you add in user, project, or local settings. Some apps that embed Claude Code can [supply their own model list](#exceptions-to-managed-settings-precedence) instead.
* [`modelSettings`](/docs/en/settings-reference#modelsettings): Claude Code resolves it one model at a time, together with [`effortLevel`](/docs/en/settings-reference#effortlevel). The `modelSettings` entry states which file's value applies to a model.

### Precedence examples

While Claude works, Claude Code shows a one-line tip under the spinner, such as "Use /config to change your default permission mode (including Plan Mode)". Suppose you want those tips off, so you set [`spinnerTipsEnabled`](/docs/en/settings-reference#spinnertipsenabled) to `false` in `~/.claude/settings.json`. Each scenario below is something that can turn them back on, and what you can do about it.

#### Team settings override personal settings

If you turn [spinner tips](/docs/en/settings-reference#spinnertipsenabled) off in `~/.claude/settings.json` and your team turns them on in `.claude/settings.json`, Claude Code uses the project value. Shared project sits above user, so you see tips in that project and nowhere else.

You can get your value back: add `"spinnerTipsEnabled": false` to `.claude/settings.local.json` in that project. Project local sits above shared project, so your sessions there stop showing tips and your teammates' sessions don't change.

#### Organization settings override everything

If your organization's managed settings set the `spinnerTipsEnabled` key to `true`, that value overrides user, project, and local settings and the `--settings` flag.

To turn the tips off, ask your administrator to change the managed value. Run `/status` to see which managed source applies.

#### The command line overrides your files for one session

You started the session with `claude --settings '{"spinnerTipsEnabled": true}'`. Command line sits above every file except managed, so that session shows tips even though your files say `false`.

You get your value back on the next session; `--settings` lasts one session and doesn't write to any file.

#### A flag or environment variable sets the same thing

Some keys have a command line flag or an environment variable that overrides the settings value regardless of which file set it: `ANTHROPIC_MODEL` overrides the [`model`](/docs/en/settings-reference#model) setting, and `--model` overrides both for a session.

Whether you can get your value back depends on the key: unset the variable or drop the flag, and check the key's entry on the [settings reference](/docs/en/settings-reference) and the variable's row on the [environment variables reference](/docs/en/env-vars) for which one Claude Code uses.

### Troubleshoot a setting that doesn't apply

When you set a key and Claude Code doesn't behave as if you had, start with `/status` to see which files it loaded, then find your symptom below. [Debug your configuration](/docs/en/debug-your-config) covers the wider checks, including a clean-configuration test.

#### A value you set is ignored

If Claude Code ignores a value you set, something else is setting the same key, the settings file can't set that value, or the file didn't load:

* **A higher level sets it.** Another settings file, a `--settings` flag, or a managed source sets the key above yours; the [stack](#settings-precedence) says which. A flag or environment variable can also override the key on its own, decided key by key; the key's entry on the [settings reference](/docs/en/settings-reference) says which one Claude Code uses, and the [`env` entry](/docs/en/settings-reference#env) covers a managed `env` value versus a shell export.
* **A security key keeps its strict value.** For a few keys Claude Code honors the restrictive value from any file, so a project `true` for [`disableClaudeAiConnectors`](/docs/en/settings-reference#disableclaudeaiconnectors) stays on; see [Exceptions to managed settings precedence](#exceptions-to-managed-settings-precedence).
* **The file can't set that value.** [`permissions.defaultMode`](/docs/en/settings-reference#permissions-defaultmode) values `auto` and `bypassPermissions` don't take effect from project or local settings; set them in user or managed settings instead, or pass `--permission-mode` for one session. Before v2.1.257, `bypassPermissions` took effect from any file.

  A telemetry export variable in an [`env`](/docs/en/settings-reference#env) block doesn't take effect from project or local settings either, apart from a few off values. [Variables Claude Code ignores in `env`](/docs/en/settings-reference#variables-claude-code-ignores-in-env) lists the variables and those values.
* **The file is broken.** Check for invalid JSON or a rejected value; see [Fix a broken settings file](#fix-a-broken-settings-file).

#### A change you made in Claude Code is lost in new sessions

When you save a choice for new sessions from inside Claude Code, such as a default model with `/model`, Claude Code writes it to your user settings file, `~/.claude/settings.json`. If you can't write to that file, for example because another tool generates it or links it to a read-only copy, the change applies to the current session and is gone in the next one. Set the key in the tool that generates the file, or replace the file with one you can write to.

If you can write to the file and the change still doesn't last, check whether the change was [for one session only](#change-a-setting-for-one-session) or [a higher level sets the same key](#a-value-you-set-is-ignored). For the `model` key, [A new session starts on a different model than you picked](/docs/en/model-config#a-new-session-starts-on-a-different-model-than-you-picked) lists more causes.

#### A managed change hasn't reached you

Managed sources reach a running session on the schedule in the [delivery table](/docs/en/managed-settings#choose-a-delivery-mechanism), so restart the session first. If `/status` then names a different source than the one your administrator changed, a higher-priority source applies; [How Claude Code combines managed sources](/docs/en/managed-settings#how-claude-code-combines-managed-sources) gives the order.

#### A committed key doesn't reach teammates

Two things keep a key in `.claude/settings.json` from applying for everyone who clones it:

* **Claude Code ignores the key in a repository file.** Check whether the [settings index](/docs/en/settings-reference#settings-index) gives the key a scope other than `Any file`. A repository file can still switch off a few such keys, and each one's entry says so on its Scope line.

  Inside the `env` key, the telemetry export variables never apply from the shared file either, apart from a few off values; see [Variables Claude Code ignores in `env`](/docs/en/settings-reference#variables-claude-code-ignores-in-env).
* **The key waits for trust.** `permissions.allow` rules, `permissions.additionalDirectories`, `extraKnownMarketplaces`, and most [`env`](/docs/en/settings-reference#env) values apply only after each teammate [trusts the folder](/docs/en/permissions#project-allow-rules-and-workspace-trust). Until then they still see prompts and don't get plugins from a marketplace the file declares. `deny` and `ask` rules apply right away.

#### Permission rules combine differently than you expected

* **You chose "Yes, and don't ask again" on a permission prompt but still get prompted for the same tool.** That choice saved an `allow` rule to your local file, and an `allow` rule there doesn't outrank an `ask` rule from a project or managed file; [how permission rules combine](/docs/en/permissions#settings-precedence) explains the order. In the VS Code extension the approval card lets you pick the destination file, including the project's shared file, which changes the rule for everyone; in the CLI, Claude Code writes only to your local file.
* **Your organization's allow rules still apply alongside yours.** That's expected: Claude Code merges [`permissions.allow`](/docs/en/settings-reference#permissions-allow) across scopes. If your organization sets [`allowManagedPermissionRulesOnly`](/docs/en/settings-reference#allowmanagedpermissionrulesonly), the key limits which of your own rules apply.

### Exceptions to managed settings precedence

For a few keys whose values restrict a session, Claude Code honors a restrictive value from a scope that otherwise couldn't override managed settings.

The following table shows the value Claude Code honors for each key, and from where:

| Key | Value Claude Code honors | Notes |
| :- | :- | :- |
| [`disableClaudeAiConnectors`](/docs/en/settings-reference#disableclaudeaiconnectors) | `true` from any scope | Honored even when a managed source sets `false` |
| [`disableRemoteControl`](/docs/en/settings-reference#disableremotecontrol) | `true` from any scope | Honored even when a managed source sets `false`. Requires Claude Code v2.1.339 or later |
| [`enableArtifact`](/docs/en/settings-reference#enableartifact) | `false` from any scope, and `disableArtifact: true` from any scope | Honored even when a managed source sets `true`; nothing turns the [Artifact tool](/docs/en/artifacts#disable-artifacts) back on. Requires Claude Code v2.1.242 or later |
| [`isolatePeerMachines`](/docs/en/settings-reference#isolatepeermachines) | `true` from `--settings`, `~/.claude/settings.json`, or `.claude/settings.local.json` | Honored even when a managed source sets `false` |
| [`permissions.blockReadsOutsideWorkingDirectories`](/docs/en/settings-reference#permissions-blockreadsoutsideworkingdirectories) | `true` from any scope | Honored even when a managed source sets `false`. Requires Claude Code v2.1.257 or later |
| [`permissions.blockWritesOutsideWorkingDirectories`](/docs/en/settings-reference#permissions-blockwritesoutsideworkingdirectories) | `true` from any scope | Honored even when a managed source sets `false`. Requires Claude Code v2.1.314 or later |
| [`permissions.denyInsteadOfPrompting`](/docs/en/settings-reference#permissions-denyinsteadofprompting) | `true` from `~/.claude/settings.json` or `--settings` | Honored even when a managed source sets `false`. Requires Claude Code v2.1.319 or later |
| [`sandbox.filesystem.disabled`](/docs/en/settings-reference#sandbox-filesystem-disabled) | `false` from `~/.claude/settings.json` or `--settings` | Honored even when a managed source sets `true`. Requires Claude Code v2.1.359 or later |
| [`sandbox.network.strictAllowlist`](/docs/en/settings-reference#sandbox-network-strictallowlist) | `true` from `~/.claude/settings.json` or `--settings` | Honored even when a managed source sets `false` |
| [`autoMode.classifyAllShell`](/docs/en/settings-reference#automode-classifyallshell) | `true` from `~/.claude/settings.json` or `--settings` | Honored even when a managed source sets `false` |
| [`remoteControlAtStartup`](/docs/en/settings-reference#remotecontrolatstartup) | `false` from `.claude/settings.json` or `.claude/settings.local.json` | Honored even when a managed source sets `true`; a project or local `true` is ignored. For a server-managed `true`, see [Enable Remote Control for all sessions](/docs/en/remote-control#enable-remote-control-for-all-sessions) |
| [`crossSessionInbound`](/docs/en/settings-reference#crosssessioninbound) | `hold` or `refuse` from `.claude/settings.local.json` | Honored over a managed, `--settings`, or user value that lets more messages through |
| [`useAutoModeDuringPlan`](/docs/en/settings-reference#useautomodeduringplan) | `false` from any managed source, `--settings`, `~/.claude/settings.json`, or `.claude/settings.local.json` | Honored even when the winning managed source sets `true`; a `false` in `.claude/settings.json` is ignored. See [the key's entry](/docs/en/settings-reference#useautomodeduringplan) for when a user or local `false` doesn't apply |
| [`syncClaudeAiSkills`](/docs/en/settings-reference#syncclaudeaiskills) | `false` from any managed source, `--settings`, `~/.claude/settings.json`, or `.claude/settings.local.json` | Honored even when the winning managed source sets `true`; a `false` in `.claude/settings.json` is ignored |
| [`syncClaudeAiPlugins`](/docs/en/settings-reference#syncclaudeaiplugins) | `false` from any managed source, `--settings`, `~/.claude/settings.json`, or `.claude/settings.local.json` | Honored even when the winning managed source sets `true`; a `false` in `.claude/settings.json` is ignored |
| [`maxEffortLevel`](/docs/en/settings-reference#maxeffortlevel) | A lower cap from any scope, including `--settings` | Honored even when the managed settings Claude Code applies set a higher cap; the lowest cap applies. Requires Claude Code v2.1.267 or later |

An app that runs Claude Code inside itself and sets [`CLAUDE_CODE_PROVIDER_MANAGED_BY_HOST`](/docs/en/env-vars) is also an exception. Claude Code takes that app's model configuration over the `model`, `fallbackModel`, `modelPicker`, and `modelOverrides` keys from every managed source, and over the model-selection variables in a managed `env` block, such as `ANTHROPIC_MODEL` and the `ANTHROPIC_DEFAULT_*_MODEL` family. Claude Code keeps a managed [`availableModels`](/docs/en/settings-reference#availablemodels) allowlist in force unless the app supplies its own.

## Settings in cloud sessions

A [cloud session](/docs/en/claude-code-on-the-web) runs in a [cloud environment](/docs/en/cloud-environments) on a fresh clone of your repository. That changes which settings reach it:

* **Cloud threads in a project**: in a cloud thread in a [project](/docs/en/claude-projects#what-threads-pick-up-from-your-repositories), none of a repository's `.claude/settings.json` permission rules, hooks, or `env` apply, however many repositories the project has. [What threads pick up from your repositories](/docs/en/claude-projects#what-threads-pick-up-from-your-repositories) lists what to use instead.
* **Shared project settings** (`.claude/settings.json`): read if the session started with one repository and none was added since. Commit a setting there to apply it in those sessions. Some sessions, such as a project's threads, [load less of the file](/docs/en/cloud-environments#what-carries-over-from-your-setup).
* **Shared project settings with several repositories**: in an Anthropic-hosted environment, a session with several repositories starts above the clones and reads only the `enabledPlugins` and `extraKnownMarketplaces` keys from each repository's `.claude/settings.json`, not permission rules, hooks, `env`, or other keys. The marketplaces a repository declares still [aren't added in a cloud session](/docs/en/cloud-environments#what-carries-over-from-your-setup). For a self-hosted environment, see [which repository's settings apply](/docs/en/self-hosted-environments-configuration#repository-settings-in-sessions-with-several-repositories).
* **User and project local settings** (`~/.claude/settings.json` and `.claude/settings.local.json`): your copies aren't read in the cloud environment. Both stay on your machine, and the local file isn't in the clone.
* **Managed settings**: a `managed-settings.json` file or MDM profile on your device doesn't reach a cloud session. Your organization's [server-managed settings](/docs/en/server-managed-settings) do; [surface coverage](/docs/en/model-config#surface-coverage) lists which cloud sessions receive them. A [self-hosted environment](/docs/en/self-hosted-environments) also reads the managed settings file in its runner image. [How Claude Code combines managed sources](/docs/en/managed-settings#how-claude-code-combines-managed-sources) says when that file applies.
* **`/config`**: in your browser at claude.ai/code, opens **Settings > Code**. To change a setting for a cloud session, set an [environment variable](/docs/en/cloud-environments#set-environment-variables) on the environment. In a session that reads your repository's `.claude/settings.json`, you can instead commit the key to that file.

[What carries over from your setup](/docs/en/cloud-environments#what-carries-over-from-your-setup) lists the rest: `CLAUDE.md`, skills, MCP servers, plugins, and credentials.

## What's next

* [All settings](/docs/en/settings-reference): every key, with where you set it and an example
* [Example settings files](/docs/en/settings-example): a personal file, a team file, and an organization's managed file
* [Configure permissions](/docs/en/permissions): allow, ask, and deny rules, and what Claude Code runs without asking
* [Environment variables](/docs/en/env-vars): the variables Claude Code reads and the `env` block
* [Debug your configuration](/docs/en/debug-your-config): when a setting doesn't apply
* [Claude directory reference](/docs/en/claude-directory): every file Claude Code reads, including subagents, MCP servers, plugins, and `CLAUDE.md`