# Example settings files
Source: https://code.claude.com/docs/en/settings-example

Realistic settings.json files for a developer, a team, and an organization: copy one, keep the keys you want, and change the values.

This page holds three example `settings.json` files, one for each place you save a setting:

* A developer's `~/.claude/settings.json`
* A team's `.claude/settings.json`, committed to the repository
* An organization's `managed-settings.json`

Each one is a plausible file for that reader, so you can see the shape and copy the parts you want. None of them is a recommended baseline. Every value comes from the key's entry on the [settings reference](/docs/en/settings-reference), which has its type, default, and where it can be set.

Each example has two tabs. **Copyable settings file** is the file as you'd save it. **What each key does** is the same file with a comment above each key; Claude Code doesn't accept comments in a settings file, so copy from the first tab.

## Your own settings

One developer's personal settings. It picks a model and effort, adjusts the terminal, and pre-approves one file read. Everything not listed keeps its default. A file like this goes in `~/.claude/settings.json`, where it applies to every project you open.

> [tab] Copyable settings file
>
> Save this as `~/.claude/settings.json`. It's valid JSON with no comments, so you can paste it as is and delete the keys you don't want.
>
> ```json ~/.claude/settings.json theme={null}
> {
>   "model": "claude-sonnet-5",
>   "modelSettings": {
>     "claude-sonnet-5": { "effortLevel": "xhigh" }
>   },
>   "editorMode": "vim",
>   "theme": "light-daltonized",
>   "statusLine": {
>     "type": "command",
>     "command": "jq -r '\"[\\(.model.display_name)] \\(.context_window.used_percentage // 0)% context\"'",
>     "padding": 2
>   },
>   "spinnerTipsEnabled": false,
>   "preferredNotifChannel": "terminal_bell",
>   "permissions": {
>     "allow": [
>       "Read(~/.zshrc)"
>     ]
>   },
>   "autoUpdatesChannel": "stable",
>   "cleanupPeriodDays": 20
> }
> ```

> [tab] What each key does
>
> The same file with a comment above each key. Read it here; copy from the other tab, because Claude Code doesn't accept comments in a settings file.
>
> ```jsonc ~/.claude/settings.json theme={null}
> {
>   // Start every session on Sonnet 5
>   "model": "claude-sonnet-5",
>   // Run Sonnet 5 above its default high level; /effort saves a level per model, and --effort sets one for a single session
>   "modelSettings": {
>     "claude-sonnet-5": { "effortLevel": "xhigh" }
>   },
>   // Vim keybindings in the prompt
>   "editorMode": "vim",
>   // The colorblind-friendly light theme
>   "theme": "light-daltonized",
>   // A status line below the prompt: model name and context used
>   "statusLine": {
>     "type": "command",
>     "command": "jq -r '\"[\\(.model.display_name)] \\(.context_window.used_percentage // 0)% context\"'",
>     "padding": 2
>   },
>   // Hide the tips that rotate under the spinner
>   "spinnerTipsEnabled": false,
>   // Ring the terminal bell for notifications, such as a finished task or a waiting permission prompt
>   "preferredNotifChannel": "terminal_bell",
>   // Let Claude Code read your .zshrc without asking
>   "permissions": {
>     "allow": [
>       "Read(~/.zshrc)"
>     ]
>   },
>   // Take updates from the stable channel
>   "autoUpdatesChannel": "stable",
>   // Delete session transcripts and other local session data older than 20 days
>   "cleanupPeriodDays": 20
> }
> ```

## A team's shared settings

One team's shared settings, committed to the repository so everyone who clones it gets the same permissions, hooks, and plugin marketplace. Save a file like this at `.claude/settings.json` at the top of the repository. What to know before you commit one:

* **Cloud sessions outside a [project](/docs/en/claude-projects#what-threads-pick-up-from-your-repositories)'s threads read it too.** A [cloud session](/docs/en/settings#settings-in-cloud-sessions) with one repository starts inside the clone, so the committed file applies there as well.
* **Telemetry goes in managed or personal settings.** Claude Code ignores the [OpenTelemetry exporter variables](/docs/en/settings-reference#variables-claude-code-ignores-in-env) in a repository's settings files, apart from some values that turn telemetry off. Set them in [managed settings](/docs/en/monitoring-usage#administrator-configuration) for your organization, or in each person's `~/.claude/settings.json`.
* **Allow rules wait for trust.** Allow rules and `extraKnownMarketplaces` entries take effect after each person [trusts this folder itself](/docs/en/permissions#project-allow-rules-and-workspace-trust), not only a parent folder; deny and ask rules apply in every session, trusted or not.
* **The hook is a script in the repo.** This file's hook runs `.claude/hooks/block-rm.sh`; [How a hook resolves](/docs/en/hooks#how-a-hook-resolves) walks through writing it.
* **Rules match the command and path as written.** `Bash(git push *)` doesn't match [`git -C . push`](/docs/en/permissions#bash-rule-limits). Some Bash commands [can still read a file that a `Read` deny rule covers](/docs/en/permissions#what-read-and-edit-rules-cover), such as `grep -r` run from the directory that contains the file.

> [tab] Copyable settings file
>
> Save this as `.claude/settings.json` at the top of the repository and commit it. It's valid JSON with no comments, so you can paste it as is and delete the keys you don't want.
>
> ```json .claude/settings.json theme={null}
> {
>   "permissions": {
>     "allow": [
>       "Bash(npm run *)"
>     ],
>     "ask": [
>       "Bash(git push *)"
>     ],
>     "deny": [
>       "Read(./.env)",
>       "Read(./.env.*)",
>       "Read(./secrets/**)"
>     ]
>   },
>   "hooks": {
>     "PreToolUse": [
>       {
>         "matcher": "Bash",
>         "hooks": [
>           {
>             "type": "command",
>             "command": "\"${CLAUDE_PROJECT_DIR}\"/.claude/hooks/block-rm.sh"
>           }
>         ]
>       }
>     ]
>   },
>   "extraKnownMarketplaces": {
>     "acme-tools": {
>       "source": {
>         "source": "github",
>         "repo": "acme-corp/claude-plugins"
>       }
>     }
>   },
>   "enabledPlugins": {
>     "code-formatter@acme-tools": true
>   },
>   "sandbox": {
>     "enabled": true,
>     "filesystem": {
>       "allowWrite": [
>         "/tmp/build"
>       ]
>     },
>     "network": {
>       "allowedDomains": [
>         "registry.npmjs.org",
>         "*.example.com"
>       ]
>     }
>   },
>   "plansDirectory": "./plans"
> }
> ```

> [tab] What each key does
>
> The same file with a comment above each key. Read it here; copy from the other tab, because Claude Code doesn't accept comments in a settings file.
>
> ```jsonc .claude/settings.json theme={null}
> {
>   "permissions": {
>     // Run npm scripts without asking
>     "allow": [
>       "Bash(npm run *)"
>     ],
>     // Confirm before git push commands
>     "ask": [
>       "Bash(git push *)"
>     ],
>     // Deny reads of env files and the secrets folder by the file tools and file commands Claude Code recognizes, such as cat
>     "deny": [
>       "Read(./.env)",
>       "Read(./.env.*)",
>       "Read(./secrets/**)"
>     ]
>   },
>   // Before every Bash tool call, run a script in the repo that can block it
>   "hooks": {
>     "PreToolUse": [
>       {
>         "matcher": "Bash",
>         "hooks": [
>           {
>             "type": "command",
>             "command": "\"${CLAUDE_PROJECT_DIR}\"/.claude/hooks/block-rm.sh"
>           }
>         ]
>       }
>     ]
>   },
>   // Register the team's plugin marketplace on every clone
>   "extraKnownMarketplaces": {
>     "acme-tools": {
>       "source": {
>         "source": "github",
>         "repo": "acme-corp/claude-plugins"
>       }
>     }
>   },
>   // Enable one plugin from that marketplace; a plugin from an external source such as a GitHub repository still needs each person to install it once
>   "enabledPlugins": {
>     "code-formatter@acme-tools": true
>   },
>   // Sandbox commands: writable build dir; npm and example.com pre-allowed
>   "sandbox": {
>     "enabled": true,
>     "filesystem": {
>       "allowWrite": [
>         "/tmp/build"
>       ]
>     },
>     "network": {
>       "allowedDomains": [
>         "registry.npmjs.org",
>         "*.example.com"
>       ]
>     }
>   },
>   // Keep plan files inside the repo
>   "plansDirectory": "./plans"
> }
> ```

## An organization's managed settings

A `managed-settings.json` file that shows the shape of the managed keys, with one plausible value for each. It isn't a recommended policy: pick the keys that match your own requirements and set your own values. The example sets these keys:

* `forceLoginMethod` and `forceLoginOrgUUID` pin the login method and organization
* `availableModels` and `enforceAvailableModels` restrict which models sessions can use
* `permissions.deny` lists two [file read rules](/docs/en/permissions#read-and-edit) and denies `curl` commands [as Claude writes them](/docs/en/permissions#bash-rule-limits)
* `disableBypassPermissionsMode` removes the bypass permission mode
* The [`allowManagedPermissionRulesOnly`](/docs/en/settings-reference#allowmanagedpermissionrulesonly) key limits which permission rules from developers' settings apply, and [`allowManagedMcpServersOnly`](/docs/en/settings-reference#allowmanagedmcpserversonly) makes the managed MCP allowlist the only one that applies
* `allowedMcpServers` pins the MCP server by URL
* `strictKnownMarketplaces` allows one plugin marketplace
* `sandbox` sandboxes commands with a fixed network allowlist and no unsandboxed retry. Its `failIfUnavailable` key [stops Claude Code from starting when the sandbox fails its startup check](/docs/en/sandbox-admin-config#enforce-sandboxing-with-managed-settings), except in an Anthropic-hosted environment
* `requiredMinimumVersion` sets a minimum Claude Code version
* `cleanupPeriodDays` shortens retention of session transcripts and other local data to seven days
* `companyAnnouncements` shows a message at startup

Administrators deploy a file like this as `managed-settings.json`, or the same JSON through MDM or [server-managed settings](/docs/en/server-managed-settings). One deployed file applies to every machine or account it reaches. To give a group different values, deploy a different file or profile to that group. On an Enterprise plan, you can instead [give the group its own configuration](/docs/en/server-managed-settings#give-groups-different-settings) in server-managed settings.

> [tab] Copyable settings file
>
> Deploy this as `managed-settings.json`, or the same JSON through MDM or the claude.ai console. It's valid JSON with no comments; replace the example organization UUID, server URL, and marketplace with your own and delete the keys you don't want.
>
> ```json managed-settings.json theme={null}
> {
>   "forceLoginMethod": "claudeai",
>   "forceLoginOrgUUID": [
>     "xxxxxxxx-xxxx-xxxx-xxxx-xxxxxxxxxxxx"
>   ],
>   "availableModels": [
>     "opus",
>     "sonnet"
>   ],
>   "enforceAvailableModels": true,
>   "permissions": {
>     "deny": [
>       "Bash(curl *)",
>       "Read(./.env)",
>       "Read(./secrets/**)"
>     ],
>     "disableBypassPermissionsMode": "disable"
>   },
>   "allowManagedPermissionRulesOnly": true,
>   "allowedMcpServers": [
>     {
>       "serverUrl": "https://api.githubcopilot.com/*"
>     }
>   ],
>   "allowManagedMcpServersOnly": true,
>   "strictKnownMarketplaces": [
>     {
>       "source": "github",
>       "repo": "acme-corp/approved-plugins"
>     }
>   ],
>   "sandbox": {
>     "enabled": true,
>     "failIfUnavailable": true,
>     "allowUnsandboxedCommands": false,
>     "network": {
>       "allowedDomains": [
>         "registry.npmjs.org",
>         "github.com"
>       ],
>       "allowManagedDomainsOnly": true
>     }
>   },
>   "requiredMinimumVersion": "2.1.285",
>   "cleanupPeriodDays": 7,
>   "companyAnnouncements": [
>     "Welcome to Acme Corp! Review our code guidelines at docs.example.com"
>   ]
> }
> ```

> [tab] What each key does
>
> The same file with a comment above each key. Read it here; copy from the other tab, because Claude Code doesn't accept comments in a settings file.
>
> ```jsonc managed-settings.json theme={null}
> {
>   // Only claude.ai logins, and only in this organization
>   "forceLoginMethod": "claudeai",
>   "forceLoginOrgUUID": [
>     "xxxxxxxx-xxxx-xxxx-xxxx-xxxxxxxxxxxx"
>   ],
>   // Only Opus and Sonnet models; with enforceAvailableModels, the Default option obeys the list too
>   "availableModels": [
>     "opus",
>     "sonnet"
>   ],
>   "enforceAvailableModels": true,
>   "permissions": {
>     // On every machine, deny curl commands, and deny reads of the project's .env file and secrets folder by the file tools and file commands Claude Code recognizes
>     "deny": [
>       "Bash(curl *)",
>       "Read(./.env)",
>       "Read(./secrets/**)"
>     ],
>     // Remove the bypass-permissions mode from every session
>     "disableBypassPermissionsMode": "disable"
>   },
>   // Limit which permission rules from user, project, and local settings apply
>   "allowManagedPermissionRulesOnly": true,
>   // Only the GitHub MCP server, matched by URL rather than by name, since a user can
>   // name any server "github". User-added servers that don't match don't load, including
>   // every stdio server when the list has only URL entries. The allowManagedMcpServersOnly
>   // key below makes this managed list the only allowlist that applies
>   "allowedMcpServers": [
>     {
>       "serverUrl": "https://api.githubcopilot.com/*"
>     }
>   ],
>   "allowManagedMcpServersOnly": true,
>   // Plugins can come only from this marketplace
>   "strictKnownMarketplaces": [
>     {
>       "source": "github",
>       "repo": "acme-corp/approved-plugins"
>     }
>   ],
>   // Turn on the sandbox, refuse to start if it can't be
>   // set up, and never let a blocked command retry outside the sandbox; network
>   // limited to npm and GitHub, and users can't add domains
>   "sandbox": {
>     "enabled": true,
>     "failIfUnavailable": true,
>     "allowUnsandboxedCommands": false,
>     "network": {
>       "allowedDomains": [
>         "registry.npmjs.org",
>         "github.com"
>       ],
>       "allowManagedDomainsOnly": true
>     }
>   },
>   // Refuse to start on versions older than 2.1.285
>   "requiredMinimumVersion": "2.1.285",
>   // Delete session transcripts and some other local data after 7 days
>   "cleanupPeriodDays": 7,
>   // A message every user sees at startup
>   "companyAnnouncements": [
>     "Welcome to Acme Corp! Review our code guidelines at docs.example.com"
>   ]
> }
> ```