# All settings
Source: https://code.claude.com/docs/en/settings-reference

Reference for Claude Code settings.json keys: where each one goes, its type and default, and a paste-ready example, with an index of keys.

[Back to index](#all-settings)

This reference page lists each key Claude Code reads from a settings file, plus the [short group of keys](#global-config-settings) it keeps in `~/.claude.json` instead. To pick a file, or check precedence, start with [Settings files and precedence](/docs/en/settings).

## Settings index

Every key below links to its entry. Scope lists the [files](/docs/en/settings#settings-files-and-who-they-affect) it can go in: `User` is `~/.claude/settings.json`, `Project` is `.claude/settings.json`, `Local` is `.claude/settings.local.json`, and `Managed` is [what your organization deploys](/docs/en/managed-settings). `Any file` means all four, and `Global config` means [`~/.claude.json`](#global-config-settings).

`Host only` keys take effect only through the [`--settings` flag](/docs/en/cli-reference#cli-flags), the Agent SDK's [`settings` option](/docs/en/agent-sdk/typescript#options), or the SDK's [`applyFlagSettings()` method](/docs/en/agent-sdk/typescript#applyflagsettings).

| Key | Description | Topic | Scope |
| :- | :- | :- | :- |
| [`advisorModel`](#advisormodel) | The advisor is deprecated and turns off starting in January 2027. Pick which model answers when Claude asks the [advisor tool](/docs/en/advisor) | Model and responses | Any file |
| [`agent`](#agent) | Start sessions as a named [subagent](/docs/en/sub-agents) with its prompt, tools, and model | Agents, sessions, and worktrees | Any file |
| [`agentPushNotifEnabled`](#agentpushnotifenabled) | Let Claude send a [push notification to your phone](/docs/en/remote-control#mobile-push-notifications) when it decides to | Remote, desktop, and notifications | Any file |
| [`allowAllClaudeAiMcps`](#allowallclaudeaimcps) | Load the [claude.ai connectors](/docs/en/mcp#use-mcp-servers-from-claude-ai) Claude Code fetches itself alongside a deployed [`managed-mcp.json`](/docs/en/managed-mcp#exclusive-control-with-managed-mcp-json) | MCP | Managed |
| [`allowClaudeInChromeWithManagedMcp`](#allowclaudeinchromewithmanagedmcp) | Let the built-in [Claude in Chrome](/docs/en/chrome) server run alongside a deployed [`managed-mcp.json`](/docs/en/managed-mcp#exclusive-control-with-managed-mcp-json) | MCP | Managed |
| [`allowedAdminConsoleOrgUUIDs`](#allowedadminconsoleorguuids) | List the Enterprise Admin Console organizations whose settings a machine accepts | Authentication and providers | Managed |
| [`allowedChannelPlugins`](#allowedchannelplugins) | Replace the default allowlist of [channel plugins](/docs/en/channels#restrict-which-channel-plugins-can-run) that can push messages | Plugins and skills | Managed |
| [`allowedHttpHookUrls`](#allowedhttphookurls) | Limit which URLs [HTTP hooks](/docs/en/hooks) can target | Hooks and automation | Any file |
| [`allowedMcpConfigFlagServers`](#allowedmcpconfigflagservers) | Let an app such as Xcode pass an [MCP server](/docs/en/mcp) to Claude Code while the [`disableSideloadFlags`](#disablesideloadflags) setting is on | MCP | Managed |
| [`allowedMcpServers`](#allowedmcpservers) | Allowlist which [MCP servers](/docs/en/mcp) users can add | MCP | Any file |
| [`allowedProviders`](#allowedproviders) | Limit which [API providers](/docs/en/third-party-integrations) a machine may use | Authentication and providers | Managed |
| [`allowManagedHooksOnly`](#allowmanagedhooksonly) | Run only the [hooks](/docs/en/hooks) your organization deploys | Hooks and automation | Managed |
| [`allowManagedMcpServersOnly`](#allowmanagedmcpserversonly) | Make the managed [MCP](/docs/en/mcp) allowlist the only one that applies | MCP | Managed |
| [`allowManagedPermissionRulesOnly`](#allowmanagedpermissionrulesonly) | Limit which [permission rules](/docs/en/permissions#managed-settings) from developers' settings apply | Permission settings | Managed |
| [`allowMobileSimulatorToolsOutsideSandbox`](#allowmobilesimulatortoolsoutsidesandbox) | Let Claude use the [desktop](/docs/en/desktop) iOS Simulator pane where managed settings require the sandbox | Tools | Managed |
| [`allowNestedModelAccessUnderForceLogin`](#allownestedmodelaccessunderforcelogin) | Allow [`--nested-model-access`](/docs/en/self-hosted-environments-reference#runner-cli-flags) on a self-hosted runner host that restricts login | Authentication and providers | Managed |
| [`alwaysThinkingEnabled`](#alwaysthinkingenabled) | Turn [extended thinking](/docs/en/model-config#extended-thinking) off for every session | Model and responses | Any file |
| [`apiKeyHelper`](#apikeyhelper) | Generate the [API credential](/docs/en/authentication#credential-management) with your own command | Authentication and providers | Any file |
| [`askUserQuestionTimeout`](#askuserquestiontimeout) | Let an unanswered question [auto-continue](/docs/en/tools-reference#question-auto-continue-timeout) after idle time | Interface and terminal | User or managed |
| [`appendPlugins`](#appendplugins) | Run your organization's [mods](/docs/en/plugins/mods/admin) after every mod a user installs | Plugins and skills | User or managed |
| [`attribution`](#attribution) | Customize the attribution Claude Code adds to commits and pull requests | Git and attribution | Any file |
| [`attribution.commit`](#attribution-commit) | Change or hide the trailer Claude Code adds to commits | Git and attribution | Any file |
| [`attribution.pr`](#attribution-pr) | Change or hide the attribution line in pull request descriptions | Git and attribution | Any file |
| [`attribution.sessionUrl`](#attribution-sessionurl) | Omit the claude.ai session link from [cloud](/docs/en/claude-code-on-the-web) and [Remote Control](/docs/en/remote-control) commits | Git and attribution | Any file |
| [`attributionProject`](#attributionproject) | Name the claude.ai Project your usage is reported under | Privacy and telemetry | Any file |
| [`attributionProjectPolicy`](#attributionprojectpolicy) | Set your organization's default Project for usage reports | Privacy and telemetry | Managed |
| [`autoCompactEnabled`](#autocompactenabled) | Turn [automatic compaction](/docs/en/context-window) off or on | Memory and context | Any file |
| [`autoCompactWindow`](#autocompactwindow) | Set how full the context gets before Claude Code [compacts](/docs/en/context-window) | Memory and context | Any file |
| [`autoConnectIde`](#autoconnectide) | Connect to a running [VS Code](/docs/en/vs-code) or [JetBrains](/docs/en/jetbrains#from-external-terminals) IDE automatically from an external terminal | Global config settings | Global config |
| [`autoContinueAtUsageLimit`](#autocontinueatusagelimit) | Wait in the open session and [continue the task automatically](/docs/en/interactive-mode#wait-for-a-usage-limit-to-reset) after a claude.ai usage limit resets | Interface and terminal | User or managed |
| [`autoInstallIdeExtension`](#autoinstallideextension) | Let `/ide` install the [IDE extension](/docs/en/vs-code#install-the-extension) from an external terminal | Global config settings | Global config |
| [`autoMemoryDirectory`](#automemorydirectory) | Store [auto memory](/docs/en/memory#auto-memory) in a directory you choose | Memory and context | Any file |
| [`autoMemoryEnabled`](#automemoryenabled) | Turn [auto memory](/docs/en/memory#auto-memory) off or on | Memory and context | Any file |
| [`autoMode`](#automode) | Add your own allow and deny rules to the [auto mode](/docs/en/permission-modes#eliminate-prompts-with-auto-mode) classifier | Permission settings | User or managed |
| [`autoMode.classifyAllShell`](#automode-classifyallshell) | Turn off the Bash and PowerShell rules in your `permissions.allow` while the [auto mode classifier](/docs/en/permission-modes#what-the-classifier-blocks-by-default) reviews commands | Permission settings | User or managed |
| [`autoScrollEnabled`](#autoscrollenabled) | [Follow new output](/docs/en/fullscreen#auto-follow) to the bottom in fullscreen rendering | Interface and terminal | Any file |
| [`autoUpdatesChannel`](#autoupdateschannel) | Follow the stable [release channel](/docs/en/setup#configure-release-channel) instead of latest | Updates and versioning | Any file |
| [`availableModels`](#availablemodels) | [Restrict which models](/docs/en/model-config#restrict-model-selection) users can pick | Model and responses | Any file |
| [`availableModelsMatch`](#availablemodelsmatch) | Make each `availableModels` model ID entry [permit only the version it names](/docs/en/model-config#block-specific-models-or-versions) | Model and responses | Managed |
| [`awaySummaryEnabled`](#awaysummaryenabled) | Turn off the [session recap](/docs/en/interactive-mode#session-recap) shown when you come back to the terminal | Remote, desktop, and notifications | Any file |
| [`awsAuthRefresh`](#awsauthrefresh) | Refresh expired [Bedrock credentials](/docs/en/amazon-bedrock#advanced-credential-configuration) in `.aws` with your own command | Authentication and providers | Any file |
| [`awsCredentialExport`](#awscredentialexport) | Supply [Bedrock credentials](/docs/en/amazon-bedrock#advanced-credential-configuration) as JSON from your own command | Authentication and providers | Any file |
| [`axScreenReader`](#axscreenreader) | Render [screen-reader friendly output](/docs/en/accessibility) | Interface and terminal | User or managed |
| [`bashEditDiffEnabled`](#basheditdiffenabled) | Record the [files that changed while a Bash command ran](/docs/en/hooks#bash) in every permission mode | Interface and terminal | User or managed |
| [`bashOutputMaxChars`](#bashoutputmaxchars) | Set how much of a successful command's [output](/docs/en/tools-reference#output-limits) Claude receives inline | Memory and context | Any file |
| [`blockedMarketplaces`](#blockedmarketplaces) | Block [plugin marketplace](/docs/en/plugins/overview) sources for your organization | Plugins and skills | Managed |
| [`browserExternalPageTools`](#browserexternalpagetools) | Keep Claude's tools off external pages in the [desktop](/docs/en/desktop) Browser pane | Tools | Managed |
| [`channelsEnabled`](#channelsenabled) | Allow [channels](/docs/en/channels#enable-channels-for-your-organization) for your organization | Plugins and skills | Managed |
| [`claudeInChromeDefaultEnabled`](#claudeinchromedefaultenabled) | Turn on [Chrome integration](/docs/en/chrome) when a session starts, in the interactive CLI and the VS Code extension | Global config settings | Global config |
| [`claudeMd`](#claudemd) | Inject organization-wide [CLAUDE.md](/docs/en/memory#deploy-organization-wide-claude-md) instructions from managed settings | Memory and context | Managed |
| [`claudeMdExcludes`](#claudemdexcludes) | Skip specific [CLAUDE.md](/docs/en/memory#exclude-specific-claude-md-files) files when memory loads | Memory and context | Any file |
| [`cleanupPeriodDays`](#cleanupperioddays) | Choose how many days Claude Code keeps [transcripts](/docs/en/data-usage#data-retention) before deleting them | Privacy and telemetry | Any file |
| [`companyAnnouncements`](#companyannouncements) | Show your organization's announcements at startup | Interface and terminal | Any file |
| [`copyFullResponse`](#copyfullresponse) | Make [`/copy`](/docs/en/commands) copy the full response without showing the picker | Global config settings | Global config |
| [`copyOnSelect`](#copyonselect) | Turn off automatic copying of text you select with the mouse in [fullscreen rendering](/docs/en/fullscreen#use-the-mouse) and agent view | Global config settings | Global config |
| [`crossSessionInbound`](#crosssessioninbound) | Choose whether Claude Code delivers [cross-session messages](/docs/en/cross-session-messaging#control-inbound-messages), shows a notice without delivering them, or refuses them | Agents, sessions, and worktrees | Any file |
| [`customHeadersHelper`](#customheadershelper) | Generate rotating HTTP headers for a [gateway](/docs/en/llm-gateway) with your own command | Authentication and providers | User or managed |
| [`defaultShell`](#defaultshell) | Choose whether Bash or PowerShell runs the shell commands you type with the [`!` prefix](/docs/en/interactive-mode#shell-mode-with-prefix) | Interface and terminal | Any file |
| [`defaultToAgentsView`](#defaulttoagentsview) | Open [agent view](/docs/en/agent-view) instead of a new conversation when you run `claude` with no arguments | Global config settings | Global config |
| [`deniedMcpServers`](#deniedmcpservers) | Block specific [MCP servers](/docs/en/mcp) by URL, command, or name | MCP | Any file |
| [`deniedModels`](#deniedmodels) | [Block specific models](/docs/en/model-config#block-specific-models-or-versions), even ones `availableModels` permits | Model and responses | Managed |
| [`desktopMcpServersListScope`](#desktopmcpserverslistscope) | Choose where the managed [MCP](/docs/en/mcp) lists apply to servers added in the [desktop app](/docs/en/desktop) | MCP | Managed |
| [`desktopSessionCleanupPeriodDays`](#desktopsessioncleanupperioddays) | Set an age limit in days for transcripts from Claude Desktop's Code tab | Privacy and telemetry | User or managed |
| [`dialogExpiry`](#dialogexpiry) | Set how long Claude Code waits for [Remote Control](/docs/en/remote-control) or an SDK host to answer a forwarded dialog before it cancels the dialog | Interface and terminal | User or managed |
| [`diffTool`](#difftool) | Choose whether Claude's proposed file changes open in the [VS Code](/docs/en/vs-code) or [JetBrains](/docs/en/jetbrains#features) diff viewer or stay in the terminal | Global config settings | Global config |
| [`disableAgentView`](#disableagentview) | Turn off background agents and [agent view](/docs/en/agent-view) | Agents, sessions, and worktrees | Any file |
| [`disableAllHooks`](#disableallhooks) | Turn off [hooks](/docs/en/hooks), a custom [status line](/docs/en/statusline), and a custom [`@` file suggestion](/docs/en/interactive-mode#quick-commands) command at once | Hooks and automation | Any file |
| [`disableArtifact`](#disableartifact) | Deprecated; use `enableArtifact` to turn the [Artifact tool](/docs/en/artifacts) off | Remote, desktop, and notifications | Any file |
| [`disableAutoMode`](#disableautomode) | Remove [auto mode](/docs/en/permission-modes#eliminate-prompts-with-auto-mode) from the permission mode cycle | Permission settings | Any file |
| [`disableBrowserExternalNavigation`](#disablebrowserexternalnavigation) | Limit the [desktop](/docs/en/desktop) Browser pane to localhost for people and Claude | Tools | Managed |
| [`disableBundledSkills`](#disablebundledskills) | Turn off [bundled skills](/docs/en/skills#bundled-skills) and [bundled workflows](/docs/en/workflows#bundled-workflows) | Plugins and skills | Any file |
| [`disableClaudeAiConnectors`](#disableclaudeaiconnectors) | Turn off [claude.ai connectors](/docs/en/mcp#disable-claude-ai-connectors) so Claude Code doesn't fetch them | MCP | Any file |
| [`disableCommandPluginSources`](#disablecommandpluginsources) | Block [plugins](/docs/en/plugins/overview) that install by running a marketplace-declared command | Plugins and skills | Managed |
| [`disableDeepLinkRegistration`](#disabledeeplinkregistration) | Stop Claude Code from registering the [`claude-cli://` handler](/docs/en/deep-links) | Remote, desktop, and notifications | Any file |
| [`disableDesktopLocalSessions`](#disabledesktoplocalsessions) | Turn off [Desktop Code sessions](/docs/en/desktop#local-sessions-on-managed-devices) that run on the device, leaving SSH to other hosts and cloud | Remote, desktop, and notifications | Managed |
| [`disableDirectMcpSkills`](#disabledirectmcpskills) | Turn [skills from MCP servers](/docs/en/mcp#turn-on-skills-for-an-organization) other than connectors on or off for your organization | MCP | Managed |
| [`disabledMcpjsonServers`](#disabledmcpjsonservers) | Reject specific servers from a project's [`.mcp.json`](/docs/en/mcp#project-scope) | MCP | Any file |
| [`disableMobileSimulatorTools`](#disablemobilesimulatortools) | Block Claude's tools in the [desktop](/docs/en/desktop) iOS Simulator pane | Tools | Managed |
| [`disableRemoteControl`](#disableremotecontrol) | Turn off [Remote Control](/docs/en/remote-control) | Remote, desktop, and notifications | Any file |
| [`disableRemotePreviewScripts`](#disableremotepreviewscripts) | Turn off scripts in HTML files that developers open in the [desktop](/docs/en/desktop#preview-html-files-in-ssh-and-wsl-sessions) app's SSH and WSL sessions | Remote, desktop, and notifications | Managed |
| [`disableSideloadFlags`](#disablesideloadflags) | Reject the CLI flags that sideload [plugins](/docs/en/plugins/overview), [subagents](/docs/en/sub-agents), and [MCP servers](/docs/en/mcp) | Enterprise and managed settings | Managed |
| [`disableSkillShellExecution`](#disableskillshellexecution) | Stop [skills](/docs/en/skills) and custom commands from running inline shell | Plugins and skills | Any file |
| [`disableWindowsBashCommandSplit`](#disablewindowsbashcommandsplit) | On Windows, stop Claude Code from splitting a long [Bash command](/docs/en/tools-reference#bash-tool-behavior) into multiple arguments | Enterprise and managed settings | Managed |
| [`disableWorkflows`](#disableworkflows) | Turn [dynamic workflows](/docs/en/workflows) off for everyone; use `enableWorkflows` for yourself | Hooks and automation | Any file |
| [`editorMode`](#editormode) | Use [vim key bindings](/docs/en/interactive-mode#vim-editor-mode) in the input prompt | Interface and terminal | Any file |
| [`effortLevel`](#effortlevel) | Set a default [effort level](/docs/en/model-config#adjust-effort-level) for models without a saved level of their own | Model and responses | Any file |
| [`emojiCompletionEnabled`](#emojicompletionenabled) | Turn off [`:shortcode:` emoji suggestions and replacement](/docs/en/interactive-mode#emoji-shortcodes) in the prompt input | Interface and terminal | Any file |
| [`enableAllProjectMcpServers`](#enableallprojectmcpservers) | Approve every server in project [`.mcp.json`](/docs/en/mcp#project-server-approvals-and-workspace-trust) files without a prompt | MCP | Any file |
| [`enableArtifact`](#enableartifact) | Turn the [Artifact tool](/docs/en/artifacts) off with a `false` in any file; no file can turn it back on | Remote, desktop, and notifications | Any file |
| [`enabledMcpjsonServers`](#enabledmcpjsonservers) | Approve specific servers from a project's [`.mcp.json`](/docs/en/mcp#project-server-approvals-and-workspace-trust) | MCP | Any file |
| [`enabledPlugins`](#enabledplugins) | Turn individual [plugins](/docs/en/plugins/overview) on or off per scope | Plugins and skills | Any file |
| [`enableWorkflows`](#enableworkflows) | Turn [dynamic workflows](/docs/en/workflows) on or off against your plan's default | Hooks and automation | Any file |
| [`enforceAnthropicSignIn`](#enforceanthropicsignin) | Require a claude.ai login on Anthropic's API, or an Enterprise Admin Console sign-in | Authentication and providers | Managed |
| [`enforceAvailableModels`](#enforceavailablemodels) | Keep the [`/model` Default choice](/docs/en/model-config#enforce-the-allowlist-for-the-default-model) inside your `availableModels` allowlist | Model and responses | Any file |
| [`env`](#env) | Set [environment variables](/docs/en/env-vars#in-settings-files) for every session and its subprocesses | Memory and context | Any file |
| [`externalEditorContext`](#externaleditorcontext) | Show Claude's last response as comments when you press [Ctrl+G](/docs/en/interactive-mode#general-controls) to edit | Global config settings | Global config |
| [`extraKnownMarketplaces`](#extraknownmarketplaces) | Register [marketplaces](/docs/en/plugins/overview#get-plugins-from-a-marketplace) for a repository or an organization | Plugins and skills | Any file |
| [`fallbackModel`](#fallbackmodel) | Name [backup models](/docs/en/model-config#fallback-model-chains) for when the primary is overloaded | Model and responses | Any file |
| [`fastMode`](#fastmode) | Turn [fast mode](/docs/en/fast-mode) on for sessions where it's available | Model and responses | Any file |
| [`fastModePerSessionOptIn`](#fastmodepersessionoptin) | Require developers to turn [fast mode](/docs/en/fast-mode) on each session | Model and responses | Any file |
| [`feedbackDrafts`](#feedbackdrafts) | Removed on December 7, 2026, together with [Claude-drafted feedback](/docs/en/tools-reference#sendfeedback-tool-behavior) | Privacy and telemetry | User or managed |
| [`feedbackSurveyRate`](#feedbacksurveyrate) | Change how often the [session quality survey](/docs/en/data-usage#session-quality-surveys) appears | Privacy and telemetry | Any file |
| [`fileCheckpointingEnabled`](#filecheckpointingenabled) | Turn off or on the file snapshots that [`/rewind`](/docs/en/checkpointing) restores | Memory and context | Any file |
| [`fileSuggestion`](#filesuggestion) | Supply [`@` file autocomplete](/docs/en/interactive-mode#quick-commands) from your own command | Interface and terminal | Any file |
| [`footerLinksRegexes`](#footerlinksregexes) | Make issue or review IDs in output into clickable links below the input box | Interface and terminal | User or managed |
| [`forceLoginGatewayUrl`](#forcelogingatewayurl) | Set the [gateway URL](/docs/en/claude-apps-gateway#set-the-gateway-url) the login screen connects to | Authentication and providers | User or managed |
| [`forceLoginMethod`](#forceloginmethod) | [Restrict login](/docs/en/authentication#restrict-login-to-your-organization) to claude.ai, Claude Console, or a [cloud gateway](/docs/en/claude-apps-gateway) | Authentication and providers | Any file |
| [`forceLoginOrgUUID`](#forceloginorguuid) | [Pin claude.ai logins to your organization](/docs/en/authentication#restrict-login-to-your-organization); only managed settings enforce it | Authentication and providers | Any file |
| [`forceRemoteSettingsRefresh`](#forceremotesettingsrefresh) | Block startup until [server-managed settings](/docs/en/server-managed-settings) are freshly fetched, in sessions that fetch them | Enterprise and managed settings | Managed |
| [`gatewayInternalNetworks`](#gatewayinternalnetworks) | Let `/login` reach a [cloud gateway](/docs/en/claude-apps-gateway#allow-a-gateway-on-public-address-space-you-own) on public IPv4 space your organization uses internally | Authentication and providers | Managed |
| [`gcpAuthRefresh`](#gcpauthrefresh) | Refresh [Google Cloud credentials](/docs/en/google-vertex-ai#advanced-credential-configuration) with your own command | Authentication and providers | Any file |
| [`hooks`](#hooks) | Run your own commands as [hooks](/docs/en/hooks) at points in Claude Code's lifecycle | Hooks and automation | Any file |
| [`httpHookAllowedEnvVars`](#httphookallowedenvvars) | Limit which env vars [HTTP hooks](/docs/en/hooks#http-hook-fields) can put in headers | Hooks and automation | Any file |
| [`idleCompaction`](#idlecompaction) | Stop Claude Code from compacting a long conversation that you've stepped away from | Memory and context | Any file |
| [`includeCoAuthoredBy`](#includecoauthoredby) | Deprecated; use `attribution` to hide or change commit and PR attribution | Git and attribution | Any file |
| [`includeGitInstructions`](#includegitinstructions) | Remove the built-in commit and PR instructions from Claude's context | Git and attribution | Any file |
| [`inferenceIdpOidc`](#inferenceidpoidc) | Have developers sign in to your [LLM gateway](/docs/en/llm-gateway) with their company accounts | Authentication and providers | Managed |
| [`inputNeededNotifEnabled`](#inputneedednotifenabled) | Get a [push notification](/docs/en/remote-control#mobile-push-notifications) when Claude is waiting on you | Remote, desktop, and notifications | Any file |
| [`isolatePeerMachines`](#isolatepeermachines) | Ask you before Claude [messages one of your sessions on another machine](/docs/en/cross-session-messaging#require-approval-for-cross-machine-messages) | Agents, sessions, and worktrees | Any file |
| [`keybindingFlavor`](#keybindingflavor) | Deprecated and has no effect; the word-editing shortcuts always [follow readline conventions](/docs/en/interactive-mode#make-ctrl-w-delete-back-to-whitespace) | Interface and terminal | Any file |
| [`language`](#language) | Have Claude respond in a language other than English | Model and responses | Any file |
| [`leftArrowOpensAgents`](#leftarrowopensagents) | Turn off the `←` shortcut that [backgrounds the session and opens agent view](/docs/en/agent-view#switch-sessions-without-leaving-the-terminal) | Global config settings | Global config |
| [`managedMcpServers`](#managedmcpservers) | Provide remote [MCP servers](/docs/en/managed-mcp#provide-servers-through-managed-settings) to every user alongside the ones they add | MCP | Managed |
| [`managedSourcesBehavior`](#managedsourcesbehavior) | Compose every [managed source](/docs/en/managed-settings#how-claude-code-combines-managed-sources) you deploy instead of using the highest-priority one alone | Enterprise and managed settings | Managed |
| [`maxEffortLevel`](#maxeffortlevel) | Cap the [effort level](/docs/en/model-config#adjust-effort-level) for every model or per model, on every provider | Model and responses | Any file |
| [`maxProseWidth`](#maxprosewidth) | Cap how wide the prose in Claude's responses runs in a wide terminal | Interface and terminal | Any file |
| [`minimumVersion`](#minimumversion) | Keep [auto-updates](/docs/en/setup#pin-a-minimum-version) from installing anything below a version | Updates and versioning | Any file |
| [`model`](#model) | Change the [model](/docs/en/model-config#setting-your-model) Claude Code starts with | Model and responses | Any file |
| [`modelOverrides`](#modeloverrides) | [Map model IDs](/docs/en/model-config#override-model-ids-per-version) to your provider's IDs, such as Bedrock ARNs | Model and responses | Any file |
| [`modelPicker`](#modelpicker) | Choose which models the [`/model` picker](/docs/en/model-config#setting-your-model) lists, in your own order and with your own labels | Model and responses | User or managed |
| [`modelPricing`](#modelpricing) | Report spend at your organization's contracted rates instead of list price | Model and responses | Managed |
| [`modelSettings`](#modelsettings) | Keep a saved [effort level](/docs/en/model-config#adjust-effort-level) or [auto-compact window](/docs/en/model-config#set-the-auto-compact-window) per model, or cap one model's effort | Model and responses | Any file |
| [`otelHeadersHelper`](#otelheadershelper) | Generate rotating [OpenTelemetry](/docs/en/monitoring-usage#dynamic-headers) headers with your own command | Authentication and providers | Any file |
| [`outputStyle`](#outputstyle) | Change Claude's role, tone, and output format with an [output style](/docs/en/output-styles) | Model and responses | Any file |
| [`parentSettingsBehavior`](#parentsettingsbehavior) | Apply or drop restrictions an [SDK or IDE host](/docs/en/managed-settings#let-an-embedding-host-add-policy) passes when you deploy [managed settings](/docs/en/managed-settings) | Enterprise and managed settings | Managed |
| [`permissionExplainerEnabled`](#permissionexplainerenabled) | Removed in v2.1.257, together with the `Ctrl+E` command explanation on shell permission prompts | Global config settings | Global config |
| [`permissions`](#permissions) | Set allow, ask, and deny rules and the default [permission mode](/docs/en/permission-modes) | Permission settings | Any file |
| [`permissions.additionalDirectories`](#permissions-additionaldirectories) | Give Claude file access to [directories outside the current one](/docs/en/permissions#working-directories) | Permission settings | Any file |
| [`permissions.allow`](#permissions-allow) | Approve listed [tool uses](/docs/en/permissions#permission-rule-syntax) without a prompt | Permission settings | Any file |
| [`permissions.ask`](#permissions-ask) | Prompt before listed [tool uses](/docs/en/permissions#permission-rule-syntax) | Permission settings | Any file |
| [`permissions.blockReadsExemptPaths`](#permissions-blockreadsexemptpaths) | Exempt folders or files from the [block on reads outside the working directories](#permissions-blockreadsoutsideworkingdirectories) | Permission settings | Host only |
| [`permissions.blockReadsOutsideWorkingDirectories`](#permissions-blockreadsoutsideworkingdirectories) | Make the file tools refuse reads outside the [working directories](/docs/en/permissions#working-directories) in every permission mode | Permission settings | Any file |
| [`permissions.blockWritesOutsideWorkingDirectories`](#permissions-blockwritesoutsideworkingdirectories) | Make the `Write`, `Edit`, and `NotebookEdit` tools refuse paths outside the [working directories](/docs/en/permissions#working-directories) in every permission mode, apart from [some of Claude Code's own files](#what-the-write-block-refuses-and-what-stays-writable) | Permission settings | Any file |
| [`permissions.defaultMode`](#permissions-defaultmode) | Set the default [permission mode](/docs/en/permission-modes#which-mode-a-session-starts-in) for new sessions | Permission settings | Any file |
| [`permissions.deny`](#permissions-deny) | Block listed [tool uses](/docs/en/permissions#permission-rule-syntax) | Permission settings | Any file |
| [`permissions.denyInsteadOfPrompting`](#permissions-denyinsteadofprompting) | Deny tool calls that would wait on a [permission prompt](/docs/en/permissions#permission-system), so a session nobody is watching keeps working | Permission settings | User or managed |
| [`permissions.disableBypassPermissionsMode`](#permissions-disablebypasspermissionsmode) | Turn off [bypassPermissions mode](/docs/en/permission-modes#skip-all-checks-with-bypasspermissions-mode) | Permission settings | Any file |
| [`plansDirectory`](#plansdirectory) | Choose where [plan mode](/docs/en/permission-modes#analyze-before-you-edit-with-plan-mode) writes plan files | Memory and context | Any file |
| [`pluginConfigs`](#pluginconfigs) | Store the answers you gave a [plugin](/docs/en/plugins/overview)'s configuration dialog | Plugins and skills | User or managed |
| [`pluginSuggestionMarketplaces`](#pluginsuggestionmarketplaces) | Choose which [marketplaces](/docs/en/plugins/org#restrict-what-users-can-install) can surface plugin install suggestions in `/plugin` | Plugins and skills | Managed |
| [`pluginTrustMessage`](#plugintrustmessage) | Add your own text to the [plugin](/docs/en/plugins/overview) trust warning | Plugins and skills | Managed |
| [`policyHelper`](#policyhelper) | Run an executable that computes [managed settings](/docs/en/managed-settings#compute-the-policy-with-a-helper-program) at startup | Enterprise and managed settings | Managed |
| [`policyHelper.path`](#policyhelper-path) | Name the [helper executable](/docs/en/managed-settings#compute-the-policy-with-a-helper-program) Claude Code runs | Enterprise and managed settings | Managed |
| [`policyHelper.refreshIntervalMs`](#policyhelper-refreshintervalms) | Re-run the [helper](/docs/en/managed-settings#compute-the-policy-with-a-helper-program) in the background on an interval | Enterprise and managed settings | Managed |
| [`policyHelper.timeoutMs`](#policyhelper-timeoutms) | Set how long Claude Code waits for the [helper](/docs/en/managed-settings#compute-the-policy-with-a-helper-program) | Enterprise and managed settings | Managed |
| [`precomputeCompactionEnabled`](#precomputecompactionenabled) | Stop Claude Code from writing the [compaction](/docs/en/context-window) summary in the background before your context fills up | Memory and context | Any file |
| [`preferredNotifChannel`](#preferrednotifchannel) | Choose a [terminal bell or desktop notification](/docs/en/terminal-config#get-a-terminal-bell-or-notification) for task completion | Remote, desktop, and notifications | Any file |
| [`prefersReducedMotion`](#prefersreducedmotion) | [Reduce or turn off](/docs/en/accessibility#accessibility-settings) spinner, shimmer, and flash animations | Interface and terminal | Any file |
| [`prependPlugins`](#prependplugins) | Run your organization's [mods](/docs/en/plugins/mods/admin) before every mod a user installs | Plugins and skills | User or managed |
| [`processWrapper`](#processwrapper) | Run Claude Code's background processes through a [corporate launcher](/docs/en/corporate-launcher) on macOS and Linux | Agents, sessions, and worktrees | User or managed |
| [`promptCacheTtl`](#promptcachettl) | Choose the [prompt cache lifetime](/docs/en/prompt-caching#cache-lifetime) for the main conversation | Model and responses | Any file |
| [`promptSuggestionEnabled`](#promptsuggestionenabled) | Hide the grayed-out [prompt suggestions](/docs/en/interactive-mode#prompt-suggestions) in the input box | Interface and terminal | Any file |
| [`prStatusFooterEnabled`](#prstatusfooterenabled) | Turn off the prompt footer's [PR review status](/docs/en/interactive-mode#pr-review-status) badge and the pull request check behind it | Global config settings | Global config |
| [`prUrlTemplate`](#prurltemplate) | Point PR links at an internal code-review tool instead of github.com | Git and attribution | Any file |
| [`remote.defaultEnvironmentId`](#remote-defaultenvironmentid) | Pick the default [cloud environment](/docs/en/cloud-environments) for `claude --cloud`; a self-hosted `ccpool_` ID is read only from user and managed settings and `--settings` | Remote, desktop, and notifications | Any file |
| [`remoteControlAtStartup`](#remotecontrolatstartup) | Connect [Remote Control](/docs/en/remote-control#enable-remote-control-for-all-sessions) automatically when a session starts | Remote, desktop, and notifications | Any file |
| [`requiredMaximumVersion`](#requiredmaximumversion) | [Refuse to start](/docs/en/setup#pin-a-minimum-version) on a version newer than your organization allows | Updates and versioning | Managed |
| [`requiredMinimumVersion`](#requiredminimumversion) | [Refuse to start](/docs/en/setup#pin-a-minimum-version) on a version older than your organization requires | Updates and versioning | Managed |
| [`respectGitignore`](#respectgitignore) | Keep gitignored files out of the [`@` file picker](/docs/en/interactive-mode#quick-commands) | Interface and terminal | Any file |
| [`respondToBashCommands`](#respondtobashcommands) | Stop Claude from responding after a [`!` shell command](/docs/en/interactive-mode#shell-mode-with-prefix) runs | Interface and terminal | Any file |
| [`sandbox`](#sandbox) | [Isolate Bash commands](/docs/en/sandboxing) from your filesystem and network on macOS, Linux, and WSL2 | Sandbox settings | Any file |
| [`sandbox.allowAppleEvents`](#sandbox-allowappleevents) | Let [sandboxed](/docs/en/sandboxing) commands send Apple Events on macOS | Sandbox settings | User or managed |
| [`sandbox.allowNestedUserNamespaces`](#sandbox-allownestedusernamespaces) | Let [sandboxed](/docs/en/sandbox-troubleshooting#chromium-or-rootless-podman-fails-inside-the-sandbox-on-linux) commands create user namespaces on Linux and WSL2 | Sandbox settings | User or managed |
| [`sandbox.allowNewRepositories`](#sandbox-allownewrepositories) | Let [sandboxed](/docs/en/sandboxing) commands clone or create Git repositories in your working directory on macOS | Sandbox settings | User or managed |
| [`sandbox.allowUnsandboxedCommands`](#sandbox-allowunsandboxedcommands) | Let Claude retry a blocked command outside the [sandbox](/docs/en/sandbox-setup#the-unsandboxed-retry-escape-hatch), or forbid it | Sandbox settings | Any file |
| [`sandbox.autoAllowBashIfSandboxed`](#sandbox-autoallowbashifsandboxed) | Run [sandboxed](/docs/en/sandbox-setup#auto-allow-mode) commands without a permission prompt | Sandbox settings | Any file |
| [`sandbox.bwrapPath`](#sandbox-bwrappath) | Point the [sandbox](/docs/en/sandboxing) at a bubblewrap binary outside `PATH` | Sandbox settings | Managed |
| [`sandbox.credentials`](#sandbox-credentials) | Deny or mask credential files and variables for [sandboxed](/docs/en/sandbox-setup#protect-credentials) commands | Sandbox settings | Any file |
| [`sandbox.credentials.allowPlaintextInject`](#sandbox-credentials-allowplaintextinject) | Let [masked credentials](#sandbox-credentials) reach plain HTTP services on trusted test networks | Sandbox settings | User or managed |
| [`sandbox.credentials.awsPairs`](#sandbox-credentials-awspairs) | Link custom-named AWS key variables into one credential for re-signing | Sandbox settings | User or managed |
| [`sandbox.credentials.envVars`](#sandbox-credentials-envvars) | Deny or mask an environment variable for [sandboxed](/docs/en/sandboxing) commands | Sandbox settings | Any file |
| [`sandbox.credentials.files`](#sandbox-credentials-files) | Block or mask reads of a credential file inside the [sandbox](/docs/en/sandboxing) | Sandbox settings | Any file |
| [`sandbox.credentials.preset`](#sandbox-credentials-preset) | Choose whether the [sandbox](/docs/en/sandbox-reference#credentials-hidden-by-default) hides common credential locations such as `~/.ssh` and `~/.aws` | Sandbox settings | User or managed |
| [`sandbox.credentials.sigv4`](#sandbox-credentials-sigv4) | Choose whether streaming, presigned, or SigV4A AWS requests fail or pass through | Sandbox settings | User or managed |
| [`sandbox.enabled`](#sandbox-enabled) | Turn on [Bash sandboxing](/docs/en/sandbox-setup#get-started) on macOS, Linux, and WSL2 | Sandbox settings | Any file |
| [`sandbox.enableWeakerNestedSandbox`](#sandbox-enableweakernestedsandbox) | Run the Linux [sandbox](/docs/en/sandboxing) inside an unprivileged container | Sandbox settings | Any file |
| [`sandbox.enableWeakerNetworkIsolation`](#sandbox-enableweakernetworkisolation) | Let `gh`, `gcloud`, and `terraform` verify TLS behind a MITM proxy inside the [sandbox](/docs/en/sandbox-troubleshooting#go-based-clis-fail-tls-verification-on-macos) on macOS | Sandbox settings | Any file |
| [`sandbox.excludedCommands`](#sandbox-excludedcommands) | Name commands Claude Code can run outside the [sandbox](/docs/en/sandboxing) | Sandbox settings | Any file |
| [`sandbox.failIfUnavailable`](#sandbox-failifunavailable) | Refuse to start when the [sandbox](/docs/en/sandboxing) fails its startup check, except in an Anthropic-hosted environment | Sandbox settings | Any file |
| [`sandbox.filesystem`](#sandbox-filesystem) | Control which paths [sandboxed](/docs/en/sandbox-reference#filesystem-isolation) commands can read and write | Sandbox settings | Any file |
| [`sandbox.filesystem.allowManagedReadPathsOnly`](#sandbox-filesystem-allowmanagedreadpathsonly) | Honor `allowRead` entries only from [managed settings](/docs/en/sandbox-admin-config#keep-developers-from-widening-the-policy) | Sandbox settings | Managed |
| [`sandbox.filesystem.allowRead`](#sandbox-filesystem-allowread) | Re-open reading inside a region that [`denyRead`](#sandbox-filesystem-denyread) blocks or that's hidden by default | Sandbox settings | Any file |
| [`sandbox.filesystem.allowWrite`](#sandbox-filesystem-allowwrite) | Add paths [sandboxed](/docs/en/sandboxing) commands can write to | Sandbox settings | Any file |
| [`sandbox.filesystem.ask`](#sandbox-filesystem-ask) | List paths to approve before [sandboxed](/docs/en/sandboxing) commands use them | Sandbox settings | Any file |
| [`sandbox.filesystem.denyRead`](#sandbox-filesystem-denyread) | Block [sandboxed](/docs/en/sandboxing) commands from reading specific paths | Sandbox settings | Any file |
| [`sandbox.filesystem.denyWrite`](#sandbox-filesystem-denywrite) | Block [sandboxed](/docs/en/sandboxing) commands from writing to specific paths | Sandbox settings | Any file |
| [`sandbox.filesystem.disabled`](#sandbox-filesystem-disabled) | Turn off filesystem isolation while keeping network isolation | Sandbox settings | User or managed |
| [`sandbox.ignoreViolations`](#sandbox-ignoreviolations) | Silence violation reports for paths a command is expected to probe | Sandbox settings | Any file |
| [`sandbox.network`](#sandbox-network) | Control which hosts, ports, and sockets [sandboxed](/docs/en/sandbox-setup#network-isolation) commands reach | Sandbox settings | Any file |
| [`sandbox.network.allowAllUnixSockets`](#sandbox-network-allowallunixsockets) | Let [sandboxed](/docs/en/sandboxing) commands connect to every Unix socket | Sandbox settings | Any file |
| [`sandbox.network.allowedDomains`](#sandbox-network-alloweddomains) | Pre-allow domains so [sandboxed](/docs/en/sandboxing) commands don't prompt for them | Sandbox settings | Any file |
| [`sandbox.network.allowLocalBinding`](#sandbox-network-allowlocalbinding) | Let [sandboxed](/docs/en/sandboxing) commands listen on network ports and connect to localhost on macOS | Sandbox settings | Any file |
| [`sandbox.network.allowMachLookup`](#sandbox-network-allowmachlookup) | Let macOS [sandboxed](/docs/en/sandboxing) tools like the iOS Simulator or Playwright reach their XPC services | Sandbox settings | Any file |
| [`sandbox.network.allowManagedDomainsOnly`](#sandbox-network-allowmanageddomainsonly) | Lock the network allowlist to [managed settings](/docs/en/sandbox-admin-config#keep-developers-from-widening-the-policy) | Sandbox settings | Managed |
| [`sandbox.network.allowUnixSockets`](#sandbox-network-allowunixsockets) | List Unix socket paths [sandboxed](/docs/en/sandboxing) commands can use on macOS | Sandbox settings | Any file |
| [`sandbox.network.deniedDomains`](#sandbox-network-denieddomains) | Block domains for [sandboxed](/docs/en/sandboxing) commands, even inside an allowed wildcard | Sandbox settings | Any file |
| [`sandbox.network.httpProxyPort`](#sandbox-network-httpproxyport) | Route [sandbox](/docs/en/sandboxing) HTTP traffic through your own proxy | Sandbox settings | Any file |
| [`sandbox.network.socksProxyPort`](#sandbox-network-socksproxyport) | Route [sandbox](/docs/en/sandboxing) SOCKS traffic through your own proxy | Sandbox settings | Any file |
| [`sandbox.network.strictAllowlist`](#sandbox-network-strictallowlist) | Deny hosts outside the [allowlist](/docs/en/sandbox-setup#network-isolation) instead of prompting | Sandbox settings | User or managed |
| [`sandbox.network.tlsTerminate`](#sandbox-network-tlsterminate) | Have the [sandbox](/docs/en/sandbox-setup#network-isolation) proxy terminate TLS so it can read HTTPS requests | Sandbox settings | User or managed |
| [`sandbox.ripgrep`](#sandbox-ripgrep) | Use your own ripgrep binary inside the [sandbox](/docs/en/sandboxing) | Sandbox settings | User or managed |
| [`sandbox.socatPath`](#sandbox-socatpath) | Point the [sandbox](/docs/en/sandboxing) proxy at a `socat` binary outside `PATH` | Sandbox settings | Managed |
| [`showClearContextOnPlanAccept`](#showclearcontextonplanaccept) | Show a "clear context" option on the [plan accept screen](/docs/en/permission-modes#review-and-approve-a-plan) | Interface and terminal | Any file |
| [`showNotificationPreviews`](#shownotificationpreviews) | Choose whether [desktop notifications](/docs/en/terminal-config#get-a-terminal-bell-or-notification) preview the conversation | Global config settings | Global config |
| [`showThinkingSummaries`](#showthinkingsummaries) | See summaries of Claude's [thinking](/docs/en/model-config#extended-thinking) instead of a collapsed stub | Model and responses | Any file |
| [`showTurnDuration`](#showturnduration) | Hide the "Cooked for" duration after each response | Interface and terminal | Any file |
| [`skillListingBudgetFraction`](#skilllistingbudgetfraction) | Reserve more or less context for the [skill listing](/docs/en/skills#skill-descriptions-are-cut-short) | Memory and context | Any file |
| [`skillListingMaxDescChars`](#skilllistingmaxdescchars) | Cap each skill's description length in the [skill listing](/docs/en/skills#skill-descriptions-are-cut-short) | Memory and context | Any file |
| [`skillOverrides`](#skilloverrides) | [Hide or collapse a skill](/docs/en/skills#override-skill-visibility-from-settings) without editing its SKILL.md | Plugins and skills | Any file |
| [`skipAutoPermissionPrompt`](#skipautopermissionprompt) | Does nothing in v2.1.353 and later | Permission settings | User or managed |
| [`skipDangerousModePermissionPrompt`](#skipdangerousmodepermissionprompt) | Skip the confirmation dialog before [bypassPermissions mode](/docs/en/permission-modes#skip-all-checks-with-bypasspermissions-mode) | Permission settings | User, local, or managed |
| [`skipWebFetchPreflight`](#skipwebfetchpreflight) | Skip the [WebFetch hostname check](/docs/en/tools-reference#webfetch-tool-behavior) when Anthropic is unreachable | Privacy and telemetry | Any file |
| [`spellcheck`](#spellcheck) | Underline misspelled words in the prompt input with a [spell checker](/docs/en/interactive-mode#check-spelling-as-you-type) you install | Interface and terminal | User or managed |
| [`spinnerTipsEnabled`](#spinnertipsenabled) | Hide tips in the spinner while Claude works | Interface and terminal | Any file |
| [`spinnerTipsOverride`](#spinnertipsoverride) | Add your own tips to the spinner rotation, or replace the built-in tips | Interface and terminal | Any file |
| [`spinnerVerbs`](#spinnerverbs) | Add or replace the verbs shown while a turn runs | Interface and terminal | Any file |
| [`sshConfigs`](#sshconfigs) | Add [SSH connections](/docs/en/desktop-ssh-admin#pre-configure-ssh-connections-for-your-team) to the Desktop environment selector | Remote, desktop, and notifications | User or managed |
| [`sshHostAllowlist`](#sshhostallowlist) | Limit which hosts [Desktop SSH sessions](/docs/en/desktop-ssh-admin#restrict-which-ssh-hosts-users-can-connect-to) can reach | Remote, desktop, and notifications | Managed |
| [`sshHostCommands`](#sshhostcommands) | Add [SSH connections whose host comes from a command](/docs/en/desktop-ssh-admin#create-an-ssh-connection-from-a-command) to the Desktop environment selector | Remote, desktop, and notifications | User or managed |
| [`statusLine`](#statusline) | Run your own command to render a [status line](/docs/en/statusline) below the prompt | Interface and terminal | Any file |
| [`strictKnownMarketplaces`](#strictknownmarketplaces) | Allowlist the [marketplace](/docs/en/plugins/overview) sources users can add and install from | Plugins and skills | Managed |
| [`strictPluginOnlyCustomization`](#strictpluginonlycustomization) | Block [skills](/docs/en/skills), [agents](/docs/en/sub-agents), [hooks](/docs/en/hooks), and [MCP servers](/docs/en/mcp) from user and project sources | Plugins and skills | Managed |
| [`strictPluginOnlyCustomization.agents`](#strictpluginonlycustomization-agents) | Block [agents](/docs/en/sub-agents) from user and project sources | Plugins and skills | Managed |
| [`strictPluginOnlyCustomization.hooks`](#strictpluginonlycustomization-hooks) | Block [hooks](/docs/en/hooks) from user and project sources | Plugins and skills | Managed |
| [`strictPluginOnlyCustomization.mcp`](#strictpluginonlycustomization-mcp) | Block [MCP servers](/docs/en/mcp) from user and project sources | Plugins and skills | Managed |
| [`strictPluginOnlyCustomization.skills`](#strictpluginonlycustomization-skills) | Block [skills](/docs/en/skills) from user and project sources | Plugins and skills | Managed |
| [`subagentPromptCacheTtl`](#subagentpromptcachettl) | Choose the [prompt cache lifetime](/docs/en/prompt-caching#cache-lifetime) for subagents and other requests outside the main conversation | Model and responses | Any file |
| [`switchModelsOnFlag`](#switchmodelsonflag) | Switch models automatically or pause when a [safety classifier](/docs/en/model-config#ask-before-switching) flags a request | Model and responses | Any file |
| [`syncClaudeAiPlugins`](#syncclaudeaiplugins) | In terminal sessions, stop loading the [plugins enabled on your claude.ai account](/docs/en/plugins/loading#synced-plugins) and stop downloading new ones | Plugins and skills | User, local, or managed |
| [`syncClaudeAiSkills`](#syncclaudeaiskills) | In terminal sessions, stop downloading the [skills enabled on your claude.ai account](/docs/en/skills#how-synced-skills-behave) | Plugins and skills | User, local, or managed |
| [`syntaxHighlightingDisabled`](#syntaxhighlightingdisabled) | Turn off syntax highlighting in diffs and code blocks | Interface and terminal | Any file |
| [`taskOutputMaxChars`](#taskoutputmaxchars) | Removed in v2.1.277, together with the `TaskOutput` tool it sized | Memory and context | Any file |
| [`teammateDefaultModel`](#teammatedefaultmodel) | Removed in v2.1.234; see [Specify teammates and models](/docs/en/agent-teams#specify-teammates-and-models) for how Claude Code picks a teammate's model | Global config settings | Global config |
| [`teammateMode`](#teammatemode) | Choose how [agent team teammates display](/docs/en/agent-teams#choose-a-display-mode) | Agents, sessions, and worktrees | Any file |
| [`terminalProgressBarEnabled`](#terminalprogressbarenabled) | Hide the terminal progress bar in terminals that support it | Interface and terminal | Any file |
| [`terminalTitleFromRename`](#terminaltitlefromrename) | Stop [`/rename`](/docs/en/sessions#name-your-sessions) and `--name` from changing the terminal tab title | Interface and terminal | Any file |
| [`theme`](#theme) | Pick the interface [color theme](/docs/en/terminal-config#match-the-color-theme), built-in or custom | Interface and terminal | Any file |
| [`timeFormat`](#timeformat) | Show the times in the interface on a 12-hour or 24-hour clock, in UTC, or with a strftime pattern | Interface and terminal | Any file |
| [`timeZone`](#timezone) | Show the times in the interface in a time zone other than your system's | Interface and terminal | Any file |
| [`tui`](#tui) | Choose the [fullscreen](/docs/en/fullscreen) or classic terminal renderer | Interface and terminal | Any file |
| [`ultracode`](#ultracode) | Have Claude plan a [workflow](/docs/en/workflows#let-claude-decide-with-ultracode) for each substantive task without being asked | Model and responses | Any file |
| [`useAutoModeDuringPlan`](#useautomodeduringplan) | Let the [auto mode](/docs/en/permission-modes#eliminate-prompts-with-auto-mode) classifier review shell commands in [plan mode](/docs/en/permission-modes#analyze-before-you-edit-with-plan-mode); set `false` to get prompts instead | Permission settings | User, local, or managed |
| [`verbose`](#verbose) | Show [full tool output](/docs/en/cli-reference#cli-flags) instead of truncated summaries; `viewMode` takes precedence when both are set | Interface and terminal | Any file |
| [`viewMode`](#viewmode) | Start every session in [default, verbose, or focus view](/docs/en/cli-reference#cli-flags) | Interface and terminal | Any file |
| [`vimInsertModeRemaps`](#viminsertmoderemaps) | Map a two-key [INSERT-mode sequence](/docs/en/interactive-mode#remap-insert-mode-key-sequences) such as `jj` to Escape | Interface and terminal | User or managed |
| [`voice`](#voice) | Turn on [voice dictation](/docs/en/voice-dictation) and pick hold or tap mode | Interface and terminal | Any file |
| [`voiceEnabled`](#voiceenabled) | Turn on [voice dictation](/docs/en/voice-dictation) with the older single-key form | Interface and terminal | Any file |
| [`wheelScrollAccelerationEnabled`](#wheelscrollaccelerationenabled) | Turn off [mouse-wheel acceleration](/docs/en/fullscreen#mouse-wheel-scrolling) in fullscreen rendering | Interface and terminal | Any file |
| [`workflowKeywordTriggerEnabled`](#workflowkeywordtriggerenabled) | Let the word `ultracode` in a prompt start a [workflow](/docs/en/workflows); set `false` to type it without starting one | Hooks and automation | Any file |
| [`workflowSizeGuideline`](#workflowsizeguideline) | Set the agent count Claude aims for in [dynamic workflows](/docs/en/workflows) | Hooks and automation | Any file |
| [`worktree`](#worktree) | Configure how Claude Code creates git [worktrees](/docs/en/worktrees) | Agents, sessions, and worktrees | Any file |
| [`worktree.baseRef`](#worktree-baseref) | Branch new [worktrees](/docs/en/worktrees) from the remote default branch or your local HEAD | Agents, sessions, and worktrees | Any file |
| [`worktree.bgIsolation`](#worktree-bgisolation) | Let background sessions edit the working copy without a [worktree](/docs/en/worktrees) | Agents, sessions, and worktrees | Any file |
| [`worktree.location`](#worktree-location) | Choose where [Desktop SSH sessions](/docs/en/desktop-ssh) create their worktrees on a remote machine | Agents, sessions, and worktrees | User |
| [`worktree.sparsePaths`](#worktree-sparsepaths) | Check out only the directories you need in each [worktree](/docs/en/worktrees) | Agents, sessions, and worktrees | Any file |
| [`worktree.symlinkDirectories`](#worktree-symlinkdirectories) | Symlink large directories into each [worktree](/docs/en/worktrees) instead of duplicating them | Agents, sessions, and worktrees | Any file |
| [`wslInheritsWindowsSettings`](#wslinheritswindowssettings) | Have WSL read [managed settings](/docs/en/managed-settings) from the Windows policy chain | Enterprise and managed settings | Managed |

## Model and responses

Choose which models Claude Code uses and how it responds. For how these settings interact with the `/model` command and environment variables, see [Model configuration](/docs/en/model-config).

### `advisorModel`

The advisor is deprecated and turns off starting in January 2027. Pick which model answers when Claude calls the server-side [advisor tool](/docs/en/advisor). Unset it to turn the advisor off. The advisor must be at least as capable as your main model. See [Choose an advisor model](/docs/en/advisor#choose-an-advisor-model) for the accepted pairings and what happens when you pick one that isn't accepted.

You don't usually edit this key by hand. Run `/advisor` to open a picker that shows the current choice, the models that can advise, and **No advisor**. Claude Code saves your pick to this key in `~/.claude/settings.json`. If you pick from a [Remote Control](/docs/en/remote-control) client or in a session attached to a remote worker, the pick applies to that session only and doesn't change this key.

If your account requires the [usage-credits consent](/docs/en/advisor#fable-advisor-and-usage-credits), accept it first by running `/model fable`. Until you do, picking Fable in `/advisor` saves nothing and Claude Code tells you to run `/model fable` first.

* **Scope**: [`Any file`](#scopes)
* **Type**: string, one of the aliases `"fable"`, `"opus"`, or `"sonnet"`, which resolve to Claude Code's current default version of that model family, or a full model ID such as `"claude-opus-5-5"`
* **Default**: unset, so the advisor is off
* **Per-session overrides**: `--advisor` takes precedence over this key for one session. [`CLAUDE_CODE_DISABLE_ADVISOR_TOOL`](/docs/en/env-vars) turns the advisor off, and this key can't turn it back on

```json settings.json theme={null}
{
  "advisorModel": "opus"
}
```

The key has no effect on providers where the advisor [isn't available](/docs/en/advisor#requirements), such as Amazon Bedrock. On Claude Platform on AWS or [Claude Models on Google Cloud (Anthropic managed)](/docs/en/claude-models-on-google-cloud-anthropic-managed), the key requires Claude Code v2.1.300 or later. `"fable"` requires [Fable access](/docs/en/advisor#choose-an-advisor-model).

### `alwaysThinkingEnabled`

Turn [extended thinking](/docs/en/model-config#extended-thinking) off for every session by setting this to `false`. Thinking is on by default, so `true` changes nothing. Most people set this through `/config` rather than by editing the file.

On models that always think, such as Opus 5.5, Sonnet 5.5, Haiku 5.5, and the Fable models, `false` has no effect. On [third-party providers](/docs/en/third-party-integrations) Claude Code omits the `thinking` parameter instead of turning thinking off, so adaptive-reasoning models may still think. With thinking turned off on the Anthropic API, Claude Code sends effort `high` instead of a higher level to models it knows [don't accept that combination](/docs/en/errors#effort-isnt-available-with-thinking-turned-off), such as Opus 5.

* **Scope**: [`Any file`](#scopes)
* **Type**: Boolean
  * `true`: no effect; thinking is already on
  * `false`: Claude Code turns extended thinking off for every session
* **Default**: unset, so thinking is on for models that support it
* **Per-session overrides**: [`MAX_THINKING_TOKENS`](/docs/en/env-vars) takes precedence over this key for one session: `0` turns thinking off, under the same model and provider limits as `false`, and a positive value turns thinking on even when this key is `false`. On adaptive-reasoning models the number itself is ignored

```json settings.json theme={null}
{
  "alwaysThinkingEnabled": false
}
```

### `availableModels`

Restrict which models users can select for the main session, [subagents](/docs/en/sub-agents), [skills](/docs/en/skills), and the [advisor](/docs/en/advisor). When you set the list in managed settings, Claude Code applies it to `/model`, `--model`, and the `model` key in a developer's own files. With the default prefix matching, the Default option can still resolve to a model outside the list. To restrict the Default option too, see [`enforceAvailableModels`](#enforceavailablemodels).

* **Scope**: [`Any file`](#scopes). Deploy it in managed settings to enforce it for an organization.
* **Type**: array of model aliases or IDs
* **Default**: unset, so every model is available

This example lets people select only Sonnet and Haiku models:

```json settings.json theme={null}
{
  "availableModels": ["sonnet", "haiku"]
}
```

A model ID entry such as `"claude-opus-5"` also permits later versions that extend it, such as Opus 5.5. To block one of those versions, use [`deniedModels`](#deniedmodels). To make each model ID entry permit only the version it names, use [`availableModelsMatch`](#availablemodelsmatch). See [Restrict model selection](/docs/en/model-config#restrict-model-selection). For third-party provider IDs, see [Pin models for third-party deployments](/docs/en/model-config#pin-models-for-third-party-deployments).

### `availableModelsMatch`

Choose how [`availableModels`](#availablemodels) entries match model IDs. By default a model ID entry also permits later versions that extend it, so `"claude-opus-5"` permits Opus 5.5. Requires Claude Code v2.1.283 or later.

* **Scope**: [`Managed`](#scopes). Claude Code ignores the key in user, project, and local settings and in `--settings`, with a warning
* **Type**: string, one of:
  * `"prefix"`: a model ID entry permits its version and any model ID that extends it with another segment
  * `"exact"`: a model ID entry permits only the version it names, so `"claude-opus-5"` permits Opus 5 but not `claude-opus-5-5`
* **Default**: `"prefix"`

This example permits Opus 5 and Sonnet 5 and no later release of either:

```json managed-settings.json theme={null}
{
  "availableModels": ["claude-opus-5", "claude-sonnet-5"],
  "availableModelsMatch": "exact"
}
```

With `"exact"`, common entries and the Default option work as follows:

* **Dated IDs**: an entry such as `"claude-opus-4-5"` also permits its dated Anthropic model ID `claude-opus-4-5-20251101`
* **Family aliases**: an alias such as `"opus"` still permits the whole family unless [another entry names a model in that family](/docs/en/model-config#merge-behavior)
* **Ignored entries**: Claude Code ignores `best`, `opusplan`, and `default`
* **Default option**: it's [limited to the listed models](/docs/en/model-config#block-specific-models-or-versions) whenever the list names at least one model or family

### `deniedModels`

Block specific models, even ones that an [`availableModels`](#availablemodels) allowlist permits. The key also works with no allowlist. Claude Code hides a blocked model from the `/model` picker and rejects it as a selection. The Default option [skips that model too](/docs/en/model-config#block-specific-models-or-versions). Requires Claude Code v2.1.283 or later.

* **Scope**: [`Managed`](#scopes). Claude Code ignores the key in user, project, and local settings and in `--settings`, with a warning
* **Type**: array of model aliases or IDs
  * A family alias such as `"opus"` blocks every model in that family
  * A model ID such as `"claude-opus-5-5"` blocks that version in every spelling, including dated and provider-specific IDs
  * A model ID with no minor version, such as `"claude-opus-5"`, also blocks later minor versions such as Opus 5.5. Write `"claude-opus-5-0"` to block Opus 5 alone
  * `best`, `opusplan`, and `default` entries are ignored
* **Default**: unset, so no model is blocked

This example permits Opus and Sonnet models and blocks Opus 5.5:

```json managed-settings.json theme={null}
{
  "availableModels": ["opus", "sonnet"],
  "deniedModels": ["claude-opus-5-5"]
}
```

See [Block specific models or versions](/docs/en/model-config#block-specific-models-or-versions).

### `effortLevel`

Set a default [effort level](/docs/en/model-config#adjust-effort-level) for models you haven't saved a level for. Lower levels are faster and cheaper on straightforward tasks, and higher levels reason more deeply on complex problems.

When you run `/effort low`, `medium`, `high`, or `xhigh` in an interactive session on your machine, Claude Code saves the level for the active model under [`modelSettings`](#modelsettings) rather than writing this key. Before v2.1.251, `/effort` wrote this key.

Within the same settings file, Claude Code uses a model's saved level rather than this key. [`modelSettings`](#modelsettings) states the cross-file precedence.

In a session attached to a remote worker, in a `-p` run, and in the Agent SDK, `/effort` applies to that session only. [Adjust effort level](/docs/en/model-config#adjust-effort-level) lists the interactive picks that also apply to that session only. The message that `/effort` prints says which happened.

* **Scope**: [`Any file`](#scopes)
* **Type**: string, one of:
  * `"low"`: the least reasoning, for short, scoped, latency-sensitive tasks that aren't intelligence-sensitive
  * `"medium"`: reduces token usage for cost-sensitive work that can trade off some intelligence
  * `"high"`: balances token usage and intelligence
  * `"xhigh"`: deeper reasoning at higher token spend
* **Default**: unset
* **Per-session overrides**: `--effort` takes precedence over this key for one session, and [`CLAUDE_CODE_EFFORT_LEVEL`](/docs/en/env-vars) takes precedence over both

```json settings.json theme={null}
{
  "effortLevel": "xhigh"
}
```

To set a default effort level for every model, add the `effortLevel` key to project, local, or managed settings, or to the settings you pass with the `--settings` flag. In your user settings file, `~/.claude/settings.json`, Claude Code ignores this key for Opus 5.5, Sonnet 5.5, Haiku 5.5, Fable 5.2, and newer models.

### `enforceAvailableModels`

The `/model` picker has a **Default** option, and [`default` model setting](/docs/en/model-config#default-model-setting) describes the model it resolves to. An [`availableModels`](#availablemodels) allowlist limits the models you can name, but with the default [prefix matching](#availablemodelsmatch), **Default** can still resolve to a model outside the list. To restrict **Default** too, set this key to `true`.

When your organization deploys any managed settings, Claude Code reads this key from the managed source alone and ignores it in your other files.

For how this key applies to the startup model checks, see [Amazon Bedrock](/docs/en/amazon-bedrock#when-your-organization-enforces-a-model-allowlist) and [Google Cloud's Agent Platform](/docs/en/google-vertex-ai#when-your-organization-enforces-a-model-allowlist).

* **Scope**: [`Any file`](#scopes)
* **Type**: Boolean
  * `true`: a non-empty `availableModels` list [applies to **Default** too](/docs/en/model-config#enforce-the-allowlist-for-the-default-model)
  * `false`: this key doesn't change how **Default** resolves
* **Default**: `false`

This example restricts named selections to Sonnet and Haiku models and makes **Default** resolve to the first of them that is available:

```json settings.json theme={null}
{
  "availableModels": ["sonnet", "haiku"],
  "enforceAvailableModels": true
}
```

This key has no effect when `availableModels` is unset or empty. See [Enforce the allowlist for the Default model](/docs/en/model-config#enforce-the-allowlist-for-the-default-model). For [Claude apps gateway](/docs/en/claude-apps-gateway) sessions, see [Start sessions on a model the policy allows](/docs/en/claude-apps-gateway-config#start-sessions-on-a-model-the-policy-allows) instead. Requires Claude Code v2.1.175 or later.

### `fallbackModel`

Name backup models for Claude Code to try, in order, when your primary model is overloaded or unavailable. Claude Code switches to the next available backup model for the rest of the turn.

A switch means one turn with a cold [prompt cache](/docs/en/prompt-caching#switching-models) on the fallback model; your next message tries the primary model first again.

* **Scope**: [`Any file`](#scopes)
* **Type**: array of model aliases or IDs; `"default"` expands to the default model
* **Default**: unset
* **Per-session overrides**: `--fallback-model` takes precedence over this key for one session

This example tries Sonnet 5 first, then Haiku 5.5, when your primary model fails:

```json settings.json theme={null}
{
  "fallbackModel": ["claude-sonnet-5", "claude-haiku-5-5"]
}
```

Unlike most array settings, this key doesn't merge across settings files: the highest-precedence file that defines it supplies the whole chain. If your project file sets `["claude-sonnet-5"]` and your user file sets `["claude-haiku-4-5"]`, the chain is `["claude-sonnet-5"]` only. Claude Code keeps at most three distinct allowed models from the list and ignores the rest. See [Fallback model chains](/docs/en/model-config#fallback-model-chains).

### `fastMode`

Turn [fast mode](/docs/en/fast-mode) on for sessions where it's available, for interactive work such as rapid iteration or live debugging where you want speed at a higher cost per token. Running `/fast` writes `fastMode: true` to `~/.claude/settings.json`, and running it again to turn fast mode off removes the key.

On [Google Cloud's Agent Platform](/docs/en/fast-mode#use-fast-mode-on-agent-platform) and [Claude Models on Google Cloud (Anthropic managed)](/docs/en/fast-mode#use-fast-mode-on-claude-models-on-google-cloud-anthropic-managed), `/fast` doesn't write this key, and Claude Code ignores a saved `true`.

* **Scope**: [`Any file`](#scopes)
* **Type**: Boolean
  * `true`: Claude Code turns fast mode on for sessions where it's available. For a saved `true` on Fable 5.2, you must also [run `/fast` while using Fable 5.2](/docs/en/fast-mode#switch-models-while-fast-mode-is-on)
  * `false`: fast mode stays off
* **Default**: unset, so fast mode is off
* **Per-session overrides**: [`CLAUDE_CODE_DISABLE_FAST_MODE`](/docs/en/env-vars) turns fast mode off for one session, and this key can't turn it back on

```json settings.json theme={null}
{
  "fastMode": true
}
```

### `fastModePerSessionOptIn`

Normally, running `/fast` saves [`fastMode`](#fastmode) to a person's user settings, so new sessions on a supported model start with fast mode on. On Fable 5.2, that happens only if they [turned it on while using Fable 5.2](/docs/en/fast-mode#switch-models-while-fast-mode-is-on). To make each person run `/fast` in each session they want it, set this key to `true`. Claude Code leaves `fastMode` in their file, so turning this key off restores the old behavior.

Owners on Team or Enterprise plans can deploy it organization-wide through [server-managed settings](/docs/en/server-managed-settings). When managed settings set the key, `/fast on` is refused outside interactive terminal sessions and reports that your organization has disabled fast mode. That covers [non-interactive mode](/docs/en/headless), the [VS Code extension](/docs/en/vs-code), and [cloud sessions](/docs/en/claude-code-on-the-web).

* **Scope**: [`Any file`](#scopes)
* **Type**: Boolean
  * `true`: a saved `fastMode: true` no longer turns fast mode on at session start, so each person runs `/fast` in each session they want it; a `fastMode: true` passed with `--settings` still counts for that session unless managed settings set this key
  * `false`: a saved `fastMode: true` works as [`fastMode`](#fastmode) describes
* **Default**: `false`

```json settings.json theme={null}
{
  "fastModePerSessionOptIn": true
}
```

See [Require per-session opt-in](/docs/en/fast-mode#require-per-session-opt-in).

### `language`

Have Claude respond in a language other than English by default. There is no fixed list for responses: Claude Code passes the value verbatim to Claude as an instruction to always respond in that language, so any language name Claude can read works. Claude Code doesn't check the value, so a misspelled name reaches Claude as written rather than producing an error. The same value sets the language for [voice dictation](/docs/en/voice-dictation#change-the-dictation-language), which does have a fixed list of [supported dictation languages](/docs/en/voice-dictation#change-the-dictation-language), and for auto-generated session titles.

* **Scope**: [`Any file`](#scopes)
* **Type**: string, any language name, such as `"japanese"`, `"spanish"`, or `"french"`; Claude Code doesn't validate it
* **Default**: unset; session titles then match the language of your conversation

```json settings.json theme={null}
{
  "language": "japanese"
}
```

### `maxEffortLevel`

Cap the [effort level](/docs/en/model-config#adjust-effort-level) a session can use, leaving lower levels available. Requires Claude Code v2.1.267 or later.

Claude Code applies the cap on the client, so some requests can run above it. Apart from those, a request for a higher level runs at the cap on every provider, including Amazon Bedrock, Google Cloud's Agent Platform, and Microsoft Foundry. That covers a level from `/effort`, the `/model` picker, `--effort`, [`CLAUDE_CODE_EFFORT_LEVEL`](/docs/en/env-vars), a skill's or subagent's `effort` frontmatter, or the model's own default.

* **Scope**: [`Any file`](#scopes). Deploy it in managed settings to enforce it for an organization. When several scopes set a cap, the lowest applies
* **Type**: string, one of `"low"`, `"medium"`, `"high"`, `"xhigh"`, or `"max"`. A `"max"` value sets no cap
* **Default**: unset, so no cap applies
* **Per-model caps**: add `maxEffortLevel` to a model's [`modelSettings`](#modelsettings) entry. That entry replaces this key for the model only within the settings source that sets both, such as your user settings or one [managed source](/docs/en/managed-settings#how-claude-code-combines-managed-sources). Set `"max"` there to exempt the model from that source's cap; Claude Code still applies caps from other sources

This example caps every model at `medium` and exempts Sonnet 4.6:

```json settings.json theme={null}
{
  "maxEffortLevel": "medium",
  "modelSettings": {
    "claude-sonnet-4-6": {
      "maxEffortLevel": "max"
    }
  }
}
```

When your organization also sets an [effort limit](/docs/en/model-config#organization-effort-limits) for a model, the lower of the two caps applies.

### `model`

Set the model every new session uses, so you don't have to pick one with `/model` each time. Setting it here doesn't stop you from switching mid-session. If your admin set an [organization default model](/docs/en/model-config#organization-default-model) to override user selection, you get that model even when you set this key in user, project, or local settings.

* **Scope**: [`Any file`](#scopes)
* **Type**: string, a model alias or full model ID
* **Default**: unset, so Claude Code uses your account's default model
* **Per-session overrides**: `--model` takes precedence over [`ANTHROPIC_MODEL`](/docs/en/env-vars), and both take precedence over this key for one session, including over a managed `model`; an [`availableModels`](#availablemodels) list still applies to the pick

```json settings.json theme={null}
{
  "model": "claude-sonnet-5"
}
```

A value here outranks [`ANTHROPIC_DEFAULT_MODEL`](/docs/en/model-config#set-a-default-model-for-new-sessions), which Claude Code uses only when nothing else selects a model.

### `modelOverrides`

Map Anthropic model IDs to provider-specific model IDs, such as Amazon Bedrock inference profile ARNs. Each model picker entry then uses its mapped value when calling the provider API. Administrators use this on [Amazon Bedrock, Google Cloud's Agent Platform, and Microsoft Foundry](/docs/en/model-config#override-model-ids-per-version) to route each model version to a specific inference profile, version name, or deployment for governance, cost allocation, or regional routing.

* **Scope**: [`Any file`](#scopes)
* **Type**: object mapping model ID to provider model ID
* **Default**: unset

This example routes every call for Opus 4.6 to the named Bedrock inference profile:

```json settings.json theme={null}
{
  "modelOverrides": {
    "claude-opus-4-6": "arn:aws:bedrock:us-east-1:123456789012:inference-profile/example"
  }
}
```

See [Override model IDs per version](/docs/en/model-config#override-model-ids-per-version).

### `modelPicker`

List the models the `/model` picker offers, in the order you write them and under labels you choose, so the picker lists the models your organization runs, after the built-in lineup or instead of it. Each row's `model` is taken verbatim, so it accepts anything `--model` accepts: an alias such as `opus`, an Anthropic model ID, or a provider-format ID for Amazon Bedrock, Google Cloud's Agent Platform, Microsoft Foundry, or an LLM gateway. Requires Claude Code v2.1.242 or later.

* **Scope**: [`User or managed`](#scopes). Claude Code reads the key from managed settings, `--settings`, and user settings, and ignores it in project and local settings so a repository you clone can't relabel the picker. The highest of those three that sets the key supplies the whole lineup, and Claude Code never combines lineups from two sources.
* **Type**: object with an `options` array of rows and an optional `replaceBuiltInOptions` Boolean
* **Default**: unset, so the picker shows the built-in lineup

This example adds two Bedrock deployments after the built-in lineup, under names your team recognizes:

```json managed-settings.json theme={null}
{
  "modelPicker": {
    "options": [
      { "model": "us.anthropic.claude-opus-4-8", "label": "Opus (production)" },
      {
        "model": "us.anthropic.claude-sonnet-4-6",
        "label": "Sonnet (production)",
        "description": "Day-to-day work"
      }
    ]
  }
}
```

#### Fields for `modelPicker`

The key takes two fields, one for the rows themselves and one for whether they replace the built-in lineup or add to it.

| Field | Type | What it does |
| :- | :- | :- |
| `options` | array of rows, each with a required `model` and optional `label`, `description`, and `behavesAs` | The rows the picker shows, in this order, except that a grayed-out row moves to the bottom. Without a `label`, Claude Code titles the row with the built-in name for a model it knows, or the model ID otherwise, and without a `description` it writes a generic second line |
| `replaceBuiltInOptions` | Boolean, default `false` | Set it to `true` to show only these rows, **Default**, and a row for the model the session is already using. Leave it unset to add these rows after the built-in lineup |

An entry in `options` can also carry an optional `behavesAs` string beside its `model`, which requires v2.1.257 or later. Set it to the ID of a model your Claude Code version already knows, such as `claude-opus-4-8`, on an entry whose `model` is newer than your version. Claude Code then applies that known model's capabilities and effort defaults to the entry instead of treating its model as unknown. The entry's label and the model ID Claude Code sends in requests don't change.

With `replaceBuiltInOptions` on, Claude Code hides every other row: the built-in lineup, the rows it adds for [`availableModels`](#availablemodels) entries, the models [gateway discovery](/docs/en/llm-gateway-protocol#model-discovery) found, and [`ANTHROPIC_CUSTOM_MODEL_OPTION`](/docs/en/model-config#add-a-custom-model-option). With it off, Claude Code skips a listed model that the built-in lineup already covers. A label changes what the picker shows, not which model Claude Code runs.

An [`availableModels`](#availablemodels) allowlist still applies to these rows. Before you add a listed model to the allowlist, read [Merge behavior](/docs/en/model-config#merge-behavior): a specific model ID narrows its family's wildcard entry. Claude Code also checks each row against the session before it shows the picker:

* **Dropped**: a row Claude Code can't serve, such as a retired model or a model your organization has no access to
* **Grayed out**: a row you can't select yet, shown with the reason
* **No row survives**: Claude Code keeps the built-in lineup, filtered by the allowlist as usual

Claude Code drops a row it can't parse and keeps the rest. See [Fix a broken settings file](/docs/en/settings#fix-a-broken-settings-file).

### `modelPricing`

Report spend at the rates your organization pays instead of list price. Set it when your organization has contracted rates, so the dollar figures developers see match your bill. Claude Code applies the rates in `/usage`, the [status line](/docs/en/statusline), the Agent SDK's `total_cost_usd`, the [`--max-budget-usd`](/docs/en/cli-reference) limit, and the [OpenTelemetry](/docs/en/monitoring-usage) cost metric and events. You supply the rates: Claude Code doesn't read them from your contract or the Claude Console. Requires Claude Code v2.1.242 or later.

* **Scope**: [`Managed`](#scopes). Deploy the key through server-managed settings, an MDM policy, a `managed-settings.json` file, or a [policy helper](/docs/en/managed-settings#compute-the-policy-with-a-helper-program). Claude Code ignores it in user, project, and local settings, in `--settings`, and on Windows in the user-writable [HKCU registry](/docs/en/managed-settings#where-each-mechanism-stores-the-policy). With server-managed settings, each session reports costs at list price until that session's [settings fetch](/docs/en/server-managed-settings#fetch-and-caching-behavior) has confirmed the setting. A host application that embeds Claude Code and sets [`CLAUDE_CODE_PROVIDER_MANAGED_BY_HOST`](/docs/en/env-vars) can supply a table of its own through the SDK [`managedSettings`](/docs/en/agent-sdk/typescript#options) option, which Claude Code uses only when no managed source sets the key and only in Claude Code v2.1.246 or later.
* **Type**: object with an optional `multiplier` and an optional `overrides` map
* **Default**: unset, so Claude Code reports list price unless a host application supplies a table

Set `multiplier` alone for a flat discount or markup, `overrides` alone for per-model rates, or both.

This example sets contracted rates for Sonnet 4.6 and then reduces every figure, the Sonnet row included, by 15%:

```json managed-settings.json theme={null}
{
  "modelPricing": {
    "multiplier": 0.85,
    "overrides": {
      "claude-sonnet-4-6": {
        "input": 2.4,
        "output": 12,
        "cacheRead": 0.24,
        "cacheWrite": 3
      }
    }
  }
}
```

Set `multiplier` above 1, up to 10, to mark every figure up. A markup requires Claude Code v2.1.271 or later. Earlier versions ignore a `multiplier` above 1 with a warning and keep the rest of the setting.

For the steps, including how to confirm the setting loaded, see [Report spend at your contracted rates](/docs/en/costs#report-spend-at-your-contracted-rates).

#### Fields for `modelPricing`

The `modelPricing` key takes two fields:

| Field | Type | What it does |
| :- | :- | :- |
| `multiplier` | number greater than 0 and at most 10 | Scales every cost Claude Code computes, whether or not an `overrides` row covers it. Below 1 is a discount, above 1 a markup |
| `overrides` | map of model ID to a rate object with `input`, `output`, `cacheRead`, `cacheWrite5m`, and `cacheWrite1h`, each 0 to 10000 | The USD-per-million-token rates for that model. See [Which models a row applies to](#which-models-a-modelpricing-row-applies-to) |

Each `overrides` row needs all five rates, except that the legacy `cacheWrite` fills in whichever cache write rate isn't set. Versions before v2.1.334 require `cacheWrite`.

To set Haiku 5.5's [long-prompt rates](/docs/en/model-config#haiku-5-5-context-window-and-pricing), add a `longPrompt` object to its row, containing `abovePromptTokens: 100000`, `input`, `output`, `cacheRead`, `cacheWrite5m`, and `cacheWrite1h`. Requires v2.1.334 or later.

Claude Code uses a row's rates exactly as you wrote them, without adding the fast-mode surcharge or the [US-only-inference rate](https://platform.claude.com/docs/en/about-claude/pricing). If you also set `multiplier`, Claude Code applies it on top of the row's rates. Claude Code drops a row with a rate it can't parse, or a `multiplier` it can't parse, and keeps the rest; see [Fix a broken settings file](/docs/en/settings#fix-a-broken-settings-file).

#### Which models a `modelPricing` row applies to

Claude Code decides which models a row applies to from the row's key:

* **A built-in model's ID**: a key Claude Code itself uses for a built-in model, whether that key is the model's own ID, such as `claude-sonnet-4-6`, or its Bedrock, Agent Platform, or Foundry ID. Claude Code applies the row to every dated snapshot ID and provider-specific ID of that model.
* **Any other key**: a key that isn't a built-in model's ID, such as a gateway model alias. Claude Code applies the row to that one ID only. When a model ID matches one of your keys exactly and also falls under a row keyed by a built-in model's ID, Claude Code uses the exact match.
* **A Bedrock application inference profile**: once Claude Code has resolved the profile to the model it routes to, through your [`modelOverrides`](#modeloverrides) map or the [`bedrock:GetInferenceProfile` lookup](/docs/en/amazon-bedrock#iam-configuration), Claude Code applies that model's row to the profile.

### `modelSettings`

Save an [effort level](/docs/en/model-config#adjust-effort-level) for each model you use. Claude Code writes `low`, `medium`, `high`, or `xhigh` here, under the model you're using, when you do either of these:

* Save the level as your default with `/effort` or the `/model` picker's effort slider in an interactive session on your machine
* Pick the level in the [VS Code extension's model picker](/docs/en/vs-code#use-the-prompt-box)

The [`effortLevel`](#effortlevel) entry lists the sessions where `/effort` applies to that session only.

* **Scope**: [`Any file`](#scopes)
* **Type**: object mapping a model name to an object with any of these fields:
  * `effortLevel`: one of `"low"`, `"medium"`, `"high"`, or `"xhigh"`
  * [`maxEffortLevel`](#maxeffortlevel): the highest effort level the model may run at
  * `autoCompactWindow`: a token count of `100000` or more, or `"auto"` for the window tuned for the model. [`/autocompact`](/docs/en/model-config#set-the-auto-compact-window) saves here. For that model, the value takes precedence over a top-level [`autoCompactWindow`](#autocompactwindow) in the same settings file. Requires Claude Code v2.1.288 or later
* **Default**: unset

Claude Code writes each entry under the model's canonical name, such as `claude-opus-5-5`, and matches that model's alias, date-suffixed, `[1m]`, and recognized provider-specific IDs to the same entry.

This example keeps Opus 5.5 at `high` while other models use their own saved or default levels:

```json settings.json theme={null}
{
  "modelSettings": {
    "claude-opus-5-5": {
      "effortLevel": "high"
    }
  }
}
```

Run `/effort auto` to clear your saved level for the model you're using. Claude Code leaves the other entries and any top-level `effortLevel` in place. To change or remove a level you saved for another model, edit its entry.

#### Effort level precedence across settings files

A model's `effortLevel` in `modelSettings` takes precedence over the top-level [`effortLevel`](#effortlevel) in the same settings file.

Across files, Claude Code resolves each model separately. It uses the highest-precedence [settings file](/docs/en/settings#settings-precedence) that sets either an `effortLevel` for that model or a top-level `effortLevel` that [applies to that model](#effortlevel). For example, an `effortLevel` in managed settings outranks a level you saved in user settings. [Adjust effort level](/docs/en/model-config#adjust-effort-level) lists what else can override a saved level, such as the `--effort` flag.

### `outputStyle`

Select an [output style](/docs/en/output-styles) by name. An output style is a saved set of instructions that changes Claude's role, tone, and output format, such as the built-in Explanatory and Learning styles or one you wrote yourself.

If you change this key during a session, Claude uses the new style starting with your next message. For what that message costs in prompt caching, see [Changing output style](/docs/en/prompt-caching#changing-output-style).

* **Scope**: [`Any file`](#scopes)
* **Type**: string, the name of a [built-in](/docs/en/output-styles#built-in-output-styles) or [custom](/docs/en/output-styles#create-a-custom-output-style) output style
* **Default**: unset, so Claude Code uses the default style

This example selects the built-in Explanatory style, which adds educational insights between tasks:

```json settings.json theme={null}
{
  "outputStyle": "Explanatory"
}
```

### `promptCacheTtl`

Choose how long the [prompt cache](/docs/en/prompt-caching) holds the main conversation. This key applies to your interactive, `-p`, and Agent SDK turns, together with the helpers Claude Code runs inline with them. The one-hour lifetime keeps the cache warm across longer breaks, and the API [bills each cache write at a higher rate](https://platform.claude.com/docs/en/build-with-claude/prompt-caching#pricing) than at the five-minute lifetime. Requires Claude Code v2.1.242 or later.

* **Scope**: [`Any file`](#scopes)
* **Type**: string, one of:
  * `"5m"`: the cache holds for five minutes
  * `"1h"`: the cache holds for an hour
* **Default**: unset, so each main-conversation request gets [its default lifetime](/docs/en/prompt-caching#which-ttl-each-request-gets)
* **Per-session overrides**: [`FORCE_PROMPT_CACHING_5M`](/docs/en/env-vars) takes precedence over everything else, then [`CLAUDE_CODE_PROMPT_CACHE_TTL`](/docs/en/env-vars), then this key, and last [`ENABLE_PROMPT_CACHING_1H`](/docs/en/env-vars)

This example keeps the main conversation on the one-hour lifetime and leaves subagents on five minutes:

```json settings.json theme={null}
{
  "promptCacheTtl": "1h",
  "subagentPromptCacheTtl": "5m"
}
```

For what each lifetime costs, see [Cache lifetime](/docs/en/prompt-caching#cache-lifetime).

### `showThinkingSummaries`

See summaries of Claude's [extended thinking](/docs/en/model-config#extended-thinking) in interactive sessions. Set it if you want the full summaries when you expand thinking with `Ctrl+O`. When unset or `false`, the Anthropic API redacts thinking blocks and Claude Code shows a collapsed stub.

* **Scope**: [`Any file`](#scopes)
* **Type**: Boolean
  * `true`: you see full thinking summaries when you expand thinking with `Ctrl+O`
  * `false`: the Anthropic API redacts thinking blocks and Claude Code shows a collapsed stub
* **Default**: `false`

```json settings.json theme={null}
{
  "showThinkingSummaries": true
}
```

Redaction changes only what you see, not what the model generates. To reduce thinking spend, [lower the budget or disable thinking](/docs/en/model-config#extended-thinking) instead.

### `subagentPromptCacheTtl`

Choose how long the [prompt cache](/docs/en/prompt-caching) holds the requests Claude Code makes outside the main conversation. This key applies to [subagents](/docs/en/sub-agents), [workflows](/docs/en/workflows), and Claude Code's own background and helper requests, such as compaction and session titles. The one-hour lifetime keeps the cache warm across longer breaks, and the API [bills each cache write at a higher rate](https://platform.claude.com/docs/en/build-with-claude/prompt-caching#pricing) than at the five-minute lifetime. Requires Claude Code v2.1.242 or later.

* **Scope**: [`Any file`](#scopes)
* **Type**: string, one of:
  * `"5m"`: the cache holds for five minutes
  * `"1h"`: the cache holds for an hour
* **Default**: unset, so each of these requests gets [its default lifetime](/docs/en/prompt-caching#which-ttl-each-request-gets)
* **Per-session overrides**: [`FORCE_PROMPT_CACHING_5M`](/docs/en/env-vars) takes precedence over everything else, then [`CLAUDE_CODE_SUBAGENT_PROMPT_CACHE_TTL`](/docs/en/env-vars), then this key, then [`ENABLE_PROMPT_CACHING_1H`](/docs/en/env-vars), which asks for the one-hour lifetime on every request. For where a subagent's own frontmatter value ranks, see [Choose the TTL yourself](/docs/en/prompt-caching#choose-the-ttl-yourself)

This example gives subagents and the other requests outside the main conversation the one-hour lifetime:

```json settings.json theme={null}
{
  "subagentPromptCacheTtl": "1h"
}
```

This key covers the requests [`promptCacheTtl`](#promptcachettl) doesn't, so set both to choose a lifetime for every request Claude Code makes. For how a subagent's cache differs from the main conversation's, see [Subagents and the cache](/docs/en/prompt-caching#subagents-and-the-cache).

### `switchModelsOnFlag`

Choose what happens when a [safety classifier flags a request](/docs/en/model-config#automatic-model-fallback): switch to the fallback model and continue, or pause so you can choose between switching and editing the prompt.

* **Scope**: [`Any file`](#scopes). Appears in `/config` as **Switch models when a message is flagged**, with the options **Switch automatically** and **Ask each time**.
* **Type**: Boolean
  * `true`: Claude Code switches to the fallback model and continues
  * `false`: in an interactive session Claude Code pauses so you can choose between switching and editing the prompt; where no dialog can show, such as a `-p` run, the flagged request ends as an error
* **Default**: unset. Claude Code switches automatically, though it may [ask first](/docs/en/model-config#ask-before-switching) in an interactive session

```json settings.json theme={null}
{
  "switchModelsOnFlag": false
}
```

See [Ask before switching](/docs/en/model-config#ask-before-switching).

### `ultracode`

Start sessions with [ultracode](/docs/en/workflows#let-claude-decide-with-ultracode) on. With it on, Claude plans a workflow for each substantive task instead of waiting for you to ask. Claude plans workflows only when [dynamic workflows](/docs/en/workflows) are enabled for you and your model supports `xhigh` effort. The key doesn't change the session's effort level: ultracode runs at whichever level the session uses. Claude Code reads this key but never writes it: `/effort ultracode` turns ultracode on for the current session only.

* **Scope**: [`Any file`](#scopes)
* **Type**: Boolean
  * `true`: sessions start with ultracode on when dynamic workflows are enabled for you and your model supports `xhigh`
  * `false`: sessions start with ultracode off
* **Default**: unset, so ultracode is off
* **Per-session overrides**: `/effort ultracode` turns ultracode on for one session without this key, and `/effort ultracode off` turns it off for one session when this key is `true`. The `--effort ultracode` flag also turns it on for one session, at `xhigh` effort

```json settings.json theme={null}
{
  "ultracode": true
}
```

The session's effort level comes from [`effortLevel`](#effortlevel), [`modelSettings`](#modelsettings), and the other [effort sources](/docs/en/model-config#adjust-effort-level), and an [effort cap](/docs/en/model-config#organization-effort-limits) such as [`maxEffortLevel`](#maxeffortlevel) lowers that level without turning ultracode off. This and the `/effort ultracode off` form require Claude Code v2.1.284 or later. Before v2.1.284, `ultracode: true` ran the session at `xhigh` effort, and an effort cap below `xhigh` kept ultracode off. An Agent SDK `apply_flag_settings` control request also accepts the key.

## Permission settings

Decide what Claude can do without asking, the default permission mode for new sessions, and what auto mode's classifier allows. For rule syntax and the permission model, see [Configure permissions](/docs/en/permissions).

### `allowManagedPermissionRulesOnly`

Limit which permission rules apply from user, project, local, and `--settings` files and from `--allowedTools`. The key covers allow, ask, and deny rules, so move the ones you rely on into managed settings.

When the sandbox is on, a developer's `Edit` and `WebFetch(domain:...)` allow rules in those files can still widen what shell commands can write to and connect to. For the settings you can lock, see [Limit which sandbox settings developers can change](/docs/en/sandbox-admin-config#keep-developers-from-widening-the-policy).

When [parent settings from an embedding host](/docs/en/managed-settings#let-an-embedding-host-add-policy) apply, Claude Code treats them as part of the managed tier. It drops their `allow` rules and `additionalDirectories`, and keeps their `deny` and `ask` rules except `Read` and `Edit` rules whose pattern starts with `!`. A host can't carve paths out of the managed rules with a `!` rule, whether or not you set this key.

`--disallowedTools` rules and the current session's `deny` and `ask` rules still apply, including after Claude Code reloads settings mid-session. They only restrict, so they can't widen what the managed rules grant. Before v2.1.257, Claude Code dropped those command-line and session rules at the first settings reload.

For what a `!` pattern in a `--disallowedTools` or session rule can carve out, see [Read and Edit rules](/docs/en/permissions#read-and-edit).

When you set this key, Claude Code v2.1.282 or later also ignores the [`allowed-tools`](/docs/en/skills#pre-approve-tools-for-a-skill) frontmatter in skills and `.claude/commands/` files from these sources:

* A repository's `.claude/` directory
* Your `~/.claude/skills/` and `~/.claude/commands/` directories, including [skills synced from claude.ai](/docs/en/skills#where-synced-skills-load)
* An `--add-dir` directory
* [Plugins declared with a `.claude-plugin` manifest](/docs/en/plugins/loading#plugins-shared-through-a-repository) inside `~/.claude/skills/` or the project's `.claude/skills/`
* Plugins installed from a marketplace or synced from claude.ai, apart from [exempt sources](/docs/en/plugins/org#exempt-plugins-from-managed-only-rules). Requires Claude Code v2.1.284 or later
* Plugins loaded for one session only, whose ids end in [`@inline`](/docs/en/plugins/loading#find-where-a-plugin-came-from), when all of these hold:
  * The session is a [Code session](/docs/en/desktop#environment-configuration) or [Cowork session](/docs/en/managed-settings#where-and-when-a-policy-applies), other than a cloud session, for which the Claude Desktop app itself starts Claude Code
  * Your managed settings set the key, not only an embedding host's [parent settings](/docs/en/managed-settings#let-an-embedding-host-add-policy)
  * The session runs Claude Code v2.1.305 or later

Skills from managed settings and bundled skills keep their `allowed-tools`. `@inline` plugins outside those Desktop sessions keep theirs too, except one named [`anthropic-skills`](/docs/en/skills#names-reserved-for-synced-skills). A skill's `disallowed-tools` still applies. For what a developer sees when Claude Code ignores the field, see [When only managed permission rules apply](/docs/en/skills#when-only-managed-permission-rules-apply).

* **Scope**: [`Managed`](#scopes)
* **Type**: Boolean
  * `true`: Claude Code limits which permission rules from user, project, local, and `--settings` files apply
  * `false`: Claude Code applies permission rules from user, project, local, and `--settings` files in addition to the managed ones
* **Default**: unset, so Claude Code applies permission rules from user, project, and local settings and from `--settings`, in addition to the managed ones

```json managed-settings.json theme={null}
{
  "allowManagedPermissionRulesOnly": true
}
```

This key doesn't lock down the MCP server allowlist; for that, set [`allowManagedMcpServersOnly`](#allowmanagedmcpserversonly). See [Managed-only settings](/docs/en/managed-settings#managed-only-settings).

### `autoMode`

Add your own rules to what the [auto mode](/docs/en/permission-modes#eliminate-prompts-with-auto-mode) classifier blocks and allows. Use it to tell the classifier which repos, buckets, and domains your organization trusts, so it stops blocking routine internal operations.

To add your rules to the classifier's [built-in rules](/docs/en/auto-mode-config#inspect-the-defaults-and-your-effective-config), include the literal string `"$defaults"` in every array you set. If you omit it, your rules [can replace the built-in ones](/docs/en/auto-mode-config#override-the-block-and-allow-rules).

* **Scope**: [`User or managed`](#scopes)
* **Type**: object with `environment`, `allow`, `soft_deny`, and `hard_deny` arrays of prose rules, plus the [`classifyAllShell`](#automode-classifyallshell) Boolean
* **Default**: unset, so the classifier uses only its [built-in rules](/docs/en/auto-mode-config#inspect-the-defaults-and-your-effective-config)

This example keeps the built-in `soft_deny` rules and adds a rule against `terraform apply` that an explicit user request can override:

```json settings.json theme={null}
{
  "autoMode": {
    "soft_deny": ["$defaults", "Never run terraform apply"]
  }
}
```

When user and managed settings set the same array, Claude Code concatenates the entries. For the rule format and how each array is applied, see [Configure auto mode](/docs/en/auto-mode-config).

### `autoMode.classifyAllShell`

Turn off the Bash and PowerShell rules in your `permissions.allow` while the auto mode classifier reviews commands. Requires Claude Code v2.1.193 or later.

* **Scope**: [`User or managed`](#scopes). Read wherever [`autoMode`](#automode) is read.
* **Type**: Boolean
  * `true`: Claude Code turns off shell allow rules for the commands Claude runs while the classifier reviews them
  * `false`: auto mode turns off some allow rules that could run arbitrary code, including tool-wide rules such as `Bash(*)` and interpreter or shell-wrapper prefixes such as `Bash(python *)`. A command that matches a shell allow rule that auto mode leaves on, such as `Bash(git push *)`, can skip the classifier. A destructive argument the rule's prefix didn't anticipate can then run without review.
* **Default**: `false`

This example turns off your shell allow rules in auto mode, so a command that Claude runs doesn't skip the classifier by matching one of those rules:

```json settings.json theme={null}
{
  "autoMode": {
    "classifyAllShell": true
  }
}
```

This key works differently in a Code Mode session. See [Suspend shell allow rules](/docs/en/auto-mode-config#route-all-shell-commands-through-the-classifier).

### `disableAutoMode`

Remove [auto mode](/docs/en/permission-modes#eliminate-prompts-with-auto-mode) from the `Shift+Tab` cycle. Any session that would otherwise [start in auto mode](/docs/en/permission-modes#which-mode-a-session-starts-in), whether from `--permission-mode auto`, a settings file, or the built-in default, starts in `default` instead. Administrators set it in managed settings to prevent developers in their organization from using auto mode.

* **Scope**: [`Any file`](#scopes). Most useful in [managed settings](/docs/en/managed-settings), where users can't override it. Also accepted under `permissions` as `permissions.disableAutoMode`.
* **Type**: the string `"disable"`
* **Default**: unset

```json settings.json theme={null}
{
  "disableAutoMode": "disable"
}
```

### `permissions`

Control which tools Claude can use without asking, which ones prompt, and which ones are blocked. Also set the default [permission mode](/docs/en/permission-modes) for new sessions. Every `permissions.*` key below nests under this object.

* **Scope**: [`Any file`](#scopes)
* **Type**: object with keys such as `allow`, `ask`, `deny`, `additionalDirectories`, `blockReadsOutsideWorkingDirectories`, `blockWritesOutsideWorkingDirectories`, `defaultMode`, `denyInsteadOfPrompting`, `disableBypassPermissionsMode`, and `disableAutoMode`
* **Default**: unset

This example approves `npm run` commands without asking, prompts before `git push`, blocks reads of `.env`, and starts sessions in `acceptEdits`:

```json settings.json theme={null}
{
  "permissions": {
    "allow": ["Bash(npm run *)"],
    "ask": ["Bash(git push *)"],
    "deny": ["Read(./.env)"],
    "defaultMode": "acceptEdits"
  }
}
```

The three rule arrays share one syntax; see [Permission rule syntax](#permission-rule-syntax) under `permissions.allow`. For how permission rules from different files combine, see [how permission rules merge across scopes](/docs/en/permissions#settings-precedence).

### `useAutoModeDuringPlan`

Choose whether Claude Code uses the auto mode classifier to review shell commands in plan mode. Appears in `/config` as **Use auto mode during plan**.

* **Scope**: [`User, local, or managed`](#scopes).
  * A `false` in managed settings or `--settings` turns the classifier review off
  * A `false` in a user or local file can also turn it off, unless you exclude that file with an option such as [`--setting-sources`](/docs/en/cli-reference#cli-flags). Ignoring an excluded file requires Claude Code v2.1.314 or later
  * [Cloud sessions](/docs/en/settings#settings-in-cloud-sessions) can ignore a `false` in a user or local file
* **Type**: Boolean
  * `true`: the same as unset; when auto mode is available, the classifier [can review shell commands during planning](/docs/en/permission-modes#analyze-before-you-edit-with-plan-mode)
  * `false`: you get a permission prompt for every command outside the built-in read-only set
* **Default**: `true`

```json settings.json theme={null}
{
  "useAutoModeDuringPlan": false
}
```

### `permissions.allow`

List the tool uses Claude Code approves without asking you. In an MCP rule, `*` can appear only in the tool name after the `mcp__<server>__` prefix, such as `mcp__github__get_*`; it can't appear in the server name.

* **Scope**: [`Any file`](#scopes)
* **Type**: array of permission rule strings
* **Default**: unset
* **Per-session overrides**: `--allowedTools` adds allow rules for one session, and a deny rule from any settings file still blocks a tool it names

This example lets Claude Code read your `.zshrc` without asking:

```json settings.json theme={null}
{
  "permissions": {
    "allow": ["Read(~/.zshrc)"]
  }
}
```

Claude Code applies `allow` rules from a project's `.claude/settings.json` only after you accept the [workspace trust dialog](/docs/en/permissions#project-allow-rules-and-workspace-trust) for that folder.

#### Permission rule syntax

Permission rules follow the format `Tool` or `Tool(specifier)`. Claude Code evaluates `deny` rules first, then `ask`, then `allow`, and the first match decides regardless of how specific each rule is; see the [permission rule evaluation order](/docs/en/permissions#manage-permissions).

Each row shows one rule shape and what it matches.

| Rule | What it matches |
| :- | :- |
| `Bash` | Every Bash command |
| `Bash(npm run *)` | Commands starting with `npm run` |
| `Read(./.env)` | Reads of the `.env` file |
| `WebFetch(domain:example.com)` | Fetch requests to example.com |

For the complete rule syntax, including wildcard behavior, tool-specific patterns for Read, Edit, WebFetch, MCP, and Agent rules, and the security limitations of Bash patterns, see [Permission rule syntax](/docs/en/permissions#permission-rule-syntax).

### `permissions.ask`

List the tool uses that prompt you for confirmation even in a permission mode that would otherwise approve them, such as `acceptEdits` or `bypassPermissions`. In `dontAsk` mode Claude Code denies a matching tool use instead of prompting.

A matching tool use can still run without your approval if a [`PermissionRequest` hook](/docs/en/hooks#permissionrequest) or a [mod](/docs/en/plugins/mods/overview#what-a-mod-can-reach) allows it. With [sandbox auto-allow](/docs/en/permissions#how-permissions-interact-with-sandboxing), sandboxed commands can skip a bare `Bash` ask rule.

* **Scope**: [`Any file`](#scopes)
* **Type**: array of permission rule strings
* **Default**: unset

```json settings.json theme={null}
{
  "permissions": {
    "ask": ["Bash(git push *)"]
  }
}
```

### `permissions.deny`

List the tool uses Claude Code blocks. Use it for files that hold API keys, secrets, or environment values: Claude Code excludes matching files from file discovery and search results, denies reads of them, and blocks the [Edit and Write tools](/docs/en/permissions#read-and-edit) on the matching paths.

Read and Edit deny rules apply to Claude's built-in file tools and to [some Bash commands](/docs/en/permissions#what-read-and-edit-rules-cover), such as `cat .env`. Other commands can still reach matching files unless the sandbox blocks them. These include a script that opens files itself and a command that reads files without naming them, such as `grep -r pattern .`. For OS-level enforcement, [enable the sandbox](/docs/en/sandboxing).

* **Scope**: [`Any file`](#scopes)
* **Type**: array of permission rule strings
* **Default**: unset
* **Per-session overrides**: `--disallowedTools` adds deny rules for one session alongside this key

This example denies reads of `.env` files, the `secrets` directory, and a credentials file, and blocks `curl` commands:

```json settings.json theme={null}
{
  "permissions": {
    "deny": [
      "Read(./.env)",
      "Read(./.env.*)",
      "Read(./secrets/**)",
      "Read(./config/credentials.json)",
      "Bash(curl *)"
    ]
  }
}
```

Tool names accept glob patterns, so `"*"` denies every tool and `"mcp__*"` denies every MCP tool. Claude Code ignores a deny rule for the [`EndConversation`](/docs/en/tools-reference#endconversation-tool-behavior) tool as long as any other tool is still available to Claude. A `Bash` deny rule matches the command as Claude writes it, so `Bash(curl *)` doesn't stop `/usr/bin/curl` or `sh -c 'curl …'`; see [what a Bash rule doesn't match](/docs/en/permissions#bash-rule-limits). This key replaces the deprecated `ignorePatterns` configuration.

### `permissions.additionalDirectories`

Give Claude file access to directories outside the one you started in, as additional [working directories](/docs/en/permissions#working-directories). Most `.claude/` configuration is [not discovered](/docs/en/permissions#additional-directories-grant-file-access-not-configuration) from these directories.

* **Scope**: [`Any file`](#scopes), with [limits on the sandbox write access](/docs/en/sandbox-admin-config#repository-settings-under-an-admin-required-sandbox) that project and local entries give
* **Type**: array of directory paths
* **Default**: unset
* **Per-session overrides**: `--add-dir` and `/add-dir` add directories for one session alongside this key

```json settings.json theme={null}
{
  "permissions": {
    "additionalDirectories": ["../docs/"]
  }
}
```

Like `allow` rules, entries in a project's `.claude/settings.json` take effect only after you accept the [workspace trust dialog](/docs/en/permissions#project-allow-rules-and-workspace-trust) for that folder.

### `permissions.blockReadsOutsideWorkingDirectories`

Make Claude's file tools refuse reads outside your [working directories](/docs/en/permissions#working-directories) in every permission mode, including `bypassPermissions`. Claude Code denies `Read`, `Grep`, `Glob`, and `LSP` calls on those paths and tells Claude to ask you to add the directory with `/add-dir`. Files Claude Code itself needs stay readable, such as your skills, plugins, rules, agents, commands, and the `CLAUDE.md` memory file under `~/.claude/`. Requires Claude Code v2.1.257 or later.

Claude Code doesn't refuse shell commands the same way:

* [Actions no mode auto-approves](/docs/en/permission-modes#actions-no-mode-auto-approves) covers when a shell command that reads such a path prompts you
* [Sandboxed commands under the block](#sandboxed-commands-under-the-block) covers what a sandboxed command can read

A Bash command that the shell parser can't trace, such as one that changes directory more than once or runs a subshell, triggers a permission prompt even in `bypassPermissions` mode. That includes commands that name only paths inside your working directories. This permission prompt doesn't apply when the command runs in the [sandbox](/docs/en/sandboxing) and the sandbox enforces the block.

In auto mode or plan mode on a direct connection to the Anthropic API, the [auto mode classifier](/docs/en/permission-modes#how-the-classifier-evaluates-actions) can review [shell commands that would otherwise prompt you](/docs/en/permission-modes#actions-no-mode-auto-approves).

* **Scope**: [`Any file`](#scopes). A `true` in any file applies, so a repository can turn the block on for itself but can't lift yours.
* **Type**: Boolean
  * `true`: Claude's file tools refuse reads outside the working directories
  * `false`: the same as unset; the block still applies if another file sets `true`
* **Default**: unset, so reads outside the working directories follow your [permission mode](/docs/en/permission-modes)

```json settings.json theme={null}
{
  "permissions": {
    "blockReadsOutsideWorkingDirectories": true
  }
}
```

To lift the block, remove the key from every settings file that sets it, then restart each running session.

Directories you add with `--add-dir`, `/add-dir`, or `additionalDirectories` in your user or managed settings count as working directories for the block. Directories added only in repository settings don't count: those in `.claude/settings.json`, and those in `.claude/settings.local.json` unless git reports that file as untracked. In a directory that isn't a git repository, or when git tracks the file, Claude Code treats `.claude/settings.local.json` as repository settings, so put directories you want to keep readable in your user settings instead.

#### Sandboxed commands under the block

When [sandboxing](/docs/en/sandboxing) is on, the block also covers sandboxed commands. Claude Code denies them read access to your home directory and to the other roots that hold user files: `/Users`, `/home`, `/root`, `/Volumes`, `/mnt`, `/media`, `/run/media`, and `/srv`. It then re-opens the working directories, [worktrees](/docs/en/worktrees) Claude Code creates in the session, the session temp directory, and the parts of `~/.claude` that commands need, such as skills and plugins. While the block is in force, `allowRead` and `allowWrite` entries from repository settings don't count.

When the session's working directory is a linked [git worktree](/docs/en/worktrees), including one Claude Code entered mid-session, the repository's common `.git` directory stays readable and writable to sandboxed commands, so git keeps working there.

In these cases the block doesn't reach sandboxed commands, while Claude's file tools keep enforcing it:

* Filesystem isolation is off through [`sandbox.filesystem.disabled`](#sandbox-filesystem-disabled)
* [`allowManagedReadPathsOnly`](#sandbox-filesystem-allowmanagedreadpathsonly) is set
* The path of the directory you started Claude Code in contains a glob character such as `*`, `?`, or `[`

Under the block, Claude Code re-opens your global git configuration files to sandboxed commands so `git` keeps your identity and settings:

* `~/.gitconfig`
* The `config`, `ignore`, and `attributes` files under `$XDG_CONFIG_HOME/git`, which defaults to `~/.config/git`
* Files your global git configuration names through `[include]`, `[includeIf]`, `core.excludesFile`, or `core.attributesFile`

Claude Code judges each file separately. When a file lies where a sandboxed command can write, directly or through a symlink, Claude Code doesn't re-open the files it names.

On Linux and WSL2, a configuration file that is a symlink can stay unreadable at its own path, and `git` then runs without it. `~/.git-credentials` and `$XDG_CONFIG_HOME/git/credentials` stay blocked.

If a re-opened file holds a secret, such as an `http.extraHeader` token, add its path to [`sandbox.filesystem.denyRead`](#sandbox-filesystem-denyread). A `denyRead` entry that covers a file always takes precedence over this re-open.

### `permissions.blockReadsExemptPaths`

Exempt folders or files from the [`blockReadsOutsideWorkingDirectories`](#permissions-blockreadsoutsideworkingdirectories) block without making them working directories. Your permission rules and mode then apply when the file tools read a listed path. The key doesn't change what a [sandboxed command](#sandboxed-commands-under-the-block) can read. Requires Claude Code v2.1.315 or later.

* **Scope**: [`Host only`](#scopes). The key has no effect with the [`--restricted` flag](/docs/en/cli-reference#cli-flags), or in a [background session](/docs/en/agent-view) on v2.1.323 or later.
* **Type**: array of absolute paths to local files or folders. For a symlink, list both the link and its target
* **Default**: unset

This command turns the read block on and exempts `/opt/shared/reference-docs`:

```bash theme={null}
claude --settings '{"permissions":{"blockReadsOutsideWorkingDirectories":true,"blockReadsExemptPaths":["/opt/shared/reference-docs"]}}'
```

### `permissions.blockWritesOutsideWorkingDirectories`

Make the `Write`, `Edit`, and `NotebookEdit` tools refuse paths outside your [working directories](/docs/en/permissions#working-directories) in every permission mode, including `bypassPermissions`, apart from [some of Claude Code's own files](#what-the-write-block-refuses-and-what-stays-writable). The key doesn't limit shell commands, MCP tools, or the programs hooks run. To limit where shell commands write, turn on [sandboxing](/docs/en/sandboxing). Requires Claude Code v2.1.314 or later.

Once the key is on, Claude Code also removes the `EnterWorktree` and `ExitWorktree` tools or refuses calls to them. To keep working in worktrees, follow [Claude has no `EnterWorktree` tool](/docs/en/worktrees#claude-has-no-enterworktree-tool).

* **Scope**: [`Any file`](#scopes). A `true` in any file the session loads applies, so a repository can turn the block on for itself but can't lift yours. In a [cloud session](/docs/en/claude-code-on-the-web), Claude Code might not apply the key, because the file tools run in a container that is itself the boundary.
* **Type**: Boolean
  * `true`: turns the block on
  * `false`: the same as unset; the block still applies if another file sets `true`
* **Default**: unset, so writes outside the working directories follow your [permission mode](/docs/en/permission-modes). The block is also on while Claude Code can't read the `permissions` object in your [managed settings](/docs/en/managed-settings#keys-that-fail-closed).

```json settings.json theme={null}
{
  "permissions": {
    "blockWritesOutsideWorkingDirectories": true
  }
}
```

To test the block, ask Claude to use the Write tool to create a file outside your working directories, such as `~/block-test.txt` if your home directory isn't one of them. Claude Code refuses the call, and the refusal says the [setting blocks writes outside the working directories](/docs/en/errors#setting-blocks-writes-outside-the-working-directories).

To lift the block, remove the key from every settings file that sets it, then restart Claude Code.

#### What the write block refuses and what stays writable

Some of Claude Code's own files stay writable, such as plan files, the [scratchpad](/docs/en/claude-directory#session-scratchpad-directory), a [background session](/docs/en/agent-view)'s `tmp` directory, and `.md` files in this project's [auto memory](/docs/en/memory#storage-location).

Along with your own files outside the working directories, the block refuses writes to:

* **Claude Code settings files**: Claude Code [refuses these writes](/docs/en/errors#writes-to-claude-code-settings-files-are-blocked) inside the working directories too, because a settings file can lift the block. Edit settings files yourself.
* **A directory that only repository settings add**: one that [`additionalDirectories`](#permissions-additionaldirectories) lists only in `.claude/settings.json`, or in `.claude/settings.local.json` unless git reports that file as untracked
* **A subagent's worktree**: an [`isolation: worktree`](/docs/en/worktrees#isolate-subagents-with-worktrees) subagent's file edits are refused when its worktree sits outside the working directories
* **Auto memory in a directory the repository chose**: a directory that [`autoMemoryDirectory`](#automemorydirectory) names in repository settings

Settings files stay refused whatever you add. To let a write through in any of the other cases, [add a working directory](#let-one-directory-through-the-read-or-write-block). `/add-dir` needs a directory that exists, so name the `.claude/worktrees` directory at the repository root for subagent worktrees.

#### Let one directory through the read or write block

To let Claude reach one directory outside the project while `blockReadsOutsideWorkingDirectories` or `blockWritesOutsideWorkingDirectories` is `true`, add it as a working directory. Run `/add-dir <directory>` in the session, pass `--add-dir <directory>` when you start Claude Code, or list it under `additionalDirectories` in your user or managed settings. No [allow rule](/docs/en/permissions#read-and-edit) lets Claude's file tools through either block.

### `permissions.defaultMode`

Set the default [permission mode](/docs/en/permission-modes) for new sessions. When you leave it unset, the [built-in default](/docs/en/permission-modes#which-mode-a-session-starts-in) for your surface applies.

* **Scope**: [`Any file`](#scopes). `auto` and `bypassPermissions` don't take effect from project or local settings, so set them in `~/.claude/settings.json` instead. Before v2.1.257, `bypassPermissions` took effect from any file. For conversations the VS Code extension starts, Claude Code reads only user, managed, and `--settings` values.
* **Type**: string, one of:
  * `"default"`: Claude Code runs file reads inside your working directories and [some other actions](/docs/en/permission-modes#available-modes) without asking
  * `"acceptEdits"`: Claude Code also runs file edits and common filesystem commands such as `mkdir` and `mv` without asking
  * `"plan"`: Claude Code reads and plans; see [plan mode](/docs/en/permission-modes#analyze-before-you-edit-with-plan-mode) for what runs during planning
  * `"auto"`: Claude Code runs without routine prompts; before actions such as shell commands and network requests run, a background classifier checks that they align with your request
  * `"dontAsk"`: Claude Code auto-denies every call that would otherwise prompt, though a [mod](/docs/en/plugins/mods/overview) you installed can still approve [some of those calls](/docs/en/permissions#precedence-among-rules-hooks-and-mods). File reads inside your working directories, other actions that need no approval, and pre-approved tools still run, apart from reads from [network paths](/docs/en/permissions#network-paths)
  * `"bypassPermissions"`: Claude Code runs everything without asking
  * `"manual"`: an alias for `"default"`
* **Default**: unset
* **Per-session overrides**: `--permission-mode`, and its equivalent `--dangerously-skip-permissions` for `bypassPermissions`, take precedence over this key for one session

```json settings.json theme={null}
{
  "permissions": {
    "defaultMode": "acceptEdits"
  }
}
```

Permission rules layer on top of every mode: `deny` rules block in every mode, including `bypassPermissions`. See [Permission modes](/docs/en/permission-modes). In cloud sessions, Claude Code honors only `acceptEdits`, `plan`, `default`, and `auto` from this key. For conversations the VS Code extension starts, see [which setting the extension reads for the starting permission mode](/docs/en/permission-modes#switch-permission-modes).

### `permissions.denyInsteadOfPrompting`

Set this to `true` to keep a session running when nobody is there to answer a permission prompt. Claude Code denies a tool call that would otherwise wait on a prompt, and the turn continues. Requires Claude Code v2.1.319 or later.

A call goes ahead if an allow rule, your [permission mode](/docs/en/permission-modes), or auto mode's classifier approves it. To allow most calls that would otherwise prompt, answer from a [`PermissionRequest` hook](/docs/en/hooks#permissionrequest).

* **Scope**: [`User or managed`](#scopes), and `--settings`. A repository can't set it for you.
* **Type**: Boolean
  * `true`: Claude Code denies calls that would otherwise prompt
  * `false`: the same as unset; calls are still denied if another of these sources sets `true`
* **Default**: unset, so a call that needs approval prompts you

In `~/.claude/settings.json`, this example starts sessions in auto mode and denies whatever would still fall back to a prompt:

```json settings.json theme={null}
{
  "permissions": {
    "defaultMode": "auto",
    "denyInsteadOfPrompting": true
  }
}
```

The key applies in `-p` runs, interactive terminal sessions, the [VS Code extension](/docs/en/vs-code), local sessions and [SSH sessions](/docs/en/desktop-ssh) in the [Desktop app](/docs/en/desktop), [subagents](/docs/en/sub-agents), and [agent teams](/docs/en/agent-teams). To deny what would prompt in a single [non-interactive](/docs/en/headless) run instead, pass [`--permission-prompts none`](/docs/en/headless#turn-off-permission-prompts-in-unattended-runs) with `-p`.

#### What else `denyInsteadOfPrompting` stops

With the setting on, Claude Code also stops these requests for an answer:

* **Question and plan tools**: Claude Code leaves out [`AskUserQuestion`](/docs/en/tools-reference#askuserquestion-tool-behavior), `EnterPlanMode`, and `ExitPlanMode`, so a session in plan mode can't leave it on its own. A teammate in an agent team keeps `EnterPlanMode` and `ExitPlanMode`
* **MCP elicitation**: Claude Code cancels an [elicitation request](/docs/en/mcp#respond-to-mcp-elicitation-requests) unless an [`Elicitation` hook](/docs/en/hooks#elicitation) answers it
* **Permission hosts**: Claude Code doesn't ask your [`canUseTool` callback](/docs/en/agent-sdk/user-input) or [`--permission-prompt-tool`](/docs/en/cli-reference#cli-flags). To approve calls from code, answer from a `PermissionRequest` hook. Some calls are denied before any hook is asked, such as [`rm -rf ~`](/docs/en/permission-modes#critical-path-removals-in-each-permission-mode) in `auto` mode when no ask rule covers it.
* **Classifier billing notice**: where the [notice about billed classifier requests](/docs/en/auto-mode-classifier-billing) would open a dialog, Claude Code doesn't show it and denies the actions that need those requests

A session can still wait on the [workspace trust dialog](/docs/en/permissions#project-allow-rules-and-workspace-trust) and on [project MCP server approval](/docs/en/mcp#project-server-approvals-and-workspace-trust). Answer both before you leave the session running.

#### Messages from `denyInsteadOfPrompting`

These messages report refused calls. They aren't prompts, so nothing waits for your answer.

The denial Claude reads can open with this text:

```text theme={null}
Permission for this tool use was denied. It requires approval, and this session has no approval surface
```

In `stream-json` output, [the runs that emit a `permission_denied` message](/docs/en/agent-sdk/typescript#sdkpermissiondeniedmessage) report this `decision_reason`:

```text theme={null}
no approval surface in this session; permission request denied automatically
```

In auto mode with the setting on, the turn ends after 20 calls in a row that the classifier blocked or a [safety check refused](/docs/en/errors#auto-mode-cannot-determine-the-safety-of-an-action), and you see this message:

```text theme={null}
20 actions were refused and no work went ahead in between, so Claude stopped.
```

A `-p` run reports that turn as `error_during_execution`.

### `permissions.disableBypassPermissionsMode`

Turn off [`bypassPermissions` mode](/docs/en/permission-modes#skip-all-checks-with-bypasspermissions-mode).

* **Scope**: [`Any file`](#scopes). Typically set in [managed settings](/docs/en/managed-settings) to enforce organizational policy.
* **Type**: the string `"disable"`
* **Default**: unset
* **Per-session overrides**: while this key is set, Claude Code ignores the `--dangerously-skip-permissions` flag and opens the session in another permission mode, such as the one in the [`permissions.defaultMode`](#permissions-defaultmode) setting

```json settings.json theme={null}
{
  "permissions": {
    "disableBypassPermissionsMode": "disable"
  }
}
```

### `skipAutoPermissionPrompt`

The `skipAutoPermissionPrompt` setting does nothing in v2.1.353 and later. Claude Code still accepts the key, so you can leave it in your settings file.

On v2.1.352 or earlier, set the key to `true` to skip the one-time terminal notice that you see after you or your organization turns on [auto mode](/docs/en/permission-modes#eliminate-prompts-with-auto-mode).

* **Scope**: [`User or managed`](#scopes). A repository can't set it for you.
* **Type**: Boolean
* **Default**: unset

```json settings.json theme={null}
{
  "skipAutoPermissionPrompt": true
}
```

### `skipDangerousModePermissionPrompt`

Skip the confirmation dialog Claude Code shows before a session enters `bypassPermissions` mode, whether from `--dangerously-skip-permissions` or from `defaultMode: "bypassPermissions"`. Claude Code writes `true` here in your user settings when you accept that dialog once.

* **Scope**: [`User, local, or managed`](#scopes), and files passed with `--settings`. [Background sessions](/docs/en/permission-modes#bypass-permissions-ignored-in-a-background-session) count only user and managed settings. An untrusted repository can't skip the dialog for you.
* **Type**: Boolean
  * `true`: Claude Code skips the confirmation dialog before a session enters `bypassPermissions` mode
  * `false`: the same as unset; the dialog appears unless another of these files sets `true`
* **Default**: unset, so the dialog appears

```json settings.json theme={null}
{
  "skipDangerousModePermissionPrompt": true
}
```

## Sandbox settings

Isolate the commands Claude runs from your filesystem, your network, and your credentials. For how sandboxing works and platform requirements, see [Sandboxing](/docs/en/sandboxing).

### `sandbox`

Isolate the Bash commands Claude runs from your filesystem and network with [sandboxing](/docs/en/sandboxing). Turn the sandbox on with `enabled`, then narrow or widen what sandboxed commands can touch with the `filesystem`, `network`, and `credentials` sub-objects. The sandbox runs on macOS, Linux, and WSL2.

* **Scope**: [`Any file`](#scopes)
* **Type**: object with `enabled`, `failIfUnavailable`, `autoAllowBashIfSandboxed`, `excludedCommands`, `allowUnsandboxedCommands`, `enableWeakerNestedSandbox`, `enableWeakerNetworkIsolation`, `allowAppleEvents`, `allowNestedUserNamespaces`, `bwrapPath`, `socatPath`, `ignoreViolations`, and `ripgrep`, plus the `filesystem`, `network`, and `credentials` objects
* **Default**: unset, so [`enabled`](#sandbox-enabled) is `false`

This turns the sandbox on, skips most permission prompts for sandboxed commands, and runs `docker compose` outside the sandbox. It also opens two extra write paths, hides your PostgreSQL password file, and pre-allows GitHub and npm:

```json settings.json theme={null}
{
  "sandbox": {
    "enabled": true,
    "autoAllowBashIfSandboxed": true,
    "excludedCommands": ["docker compose *"],
    "filesystem": {
      "allowWrite": ["/tmp/build", "~/.kube"],
      "denyRead": ["~/.pgpass"]
    },
    "network": {
      "allowedDomains": ["github.com", "*.npmjs.org"]
    }
  }
}
```

If you set the `enabled` or `failIfUnavailable` key in managed settings, the managed value applies. Claude Code merges array keys across the settings scopes the session loads, so a developer can append entries; see [Limit which sandbox settings developers can change](/docs/en/sandbox-admin-config#keep-developers-from-widening-the-policy) for the managed-only locks. To require Bash sandboxing for an organization, see [Deploy a Bash sandboxing policy](/docs/en/sandbox-admin-config#enforce-sandboxing-with-managed-settings).

### `sandbox.enabled`

Turn on [sandboxing](/docs/en/sandboxing) for Bash commands. When you pick a mode in the `/sandbox` panel, Claude Code writes this key to `.claude/settings.local.json` for the current project; set it in `~/.claude/settings.json` to sandbox every project.

* **Scope**: [`Any file`](#scopes), with [limits on project and local settings](/docs/en/sandbox-admin-config#repository-settings-under-an-admin-required-sandbox)
* **Type**: Boolean
  * `true`: Claude Code sandboxes Bash commands
  * `false`: Bash commands run unsandboxed by default. On Linux and WSL2, some filesystem limits still apply while [`CLAUDE_CODE_SUBPROCESS_ENV_SCRUB`](/docs/en/env-vars#what-the-subprocess-environment-scrub-removes) is set to `1`
* **Default**: `false`

```json settings.json theme={null}
{
  "sandbox": {
    "enabled": true
  }
}
```

On Linux and WSL2 the sandbox needs `bubblewrap` and `socat`; see [Set up Linux and WSL2](/docs/en/sandbox-setup#set-up-linux-and-wsl2). When the sandbox can't start, Claude Code runs commands unsandboxed unless you also set [`failIfUnavailable`](#sandbox-failifunavailable).

### `sandbox.failIfUnavailable`

Make Claude Code exit with an error at startup when `sandbox.enabled` is `true` but the sandbox can't start because the platform doesn't support it or the dependency check fails. Without this key, Claude Code runs commands unsandboxed. Managed deployments that require sandboxing can use this setting.

On a platform the sandbox doesn't support, Claude Code doesn't start with this key on. See [Choose a rollout option for Windows computers](/docs/en/sandbox-admin-config#plan-for-native-windows).

* **Scope**: [`Any file`](#scopes), with [limits on project and local settings](/docs/en/sandbox-admin-config#repository-settings-under-an-admin-required-sandbox)
* **Type**: Boolean
  * `true`: Claude Code exits with an error when `sandbox.enabled` is `true` but the sandbox fails its startup check for platform support and dependencies
    * In an [Anthropic-hosted environment](/docs/en/cloud-environments), Claude Code can start anyway and run commands unsandboxed
    * If the sandbox passes that check and then fails to initialize, the session runs and Claude Code [refuses each sandboxed command](/docs/en/sandbox-troubleshooting#commands-refused-with-sandbox-is-required)
  * `false`: Claude Code can run commands unsandboxed when the sandbox can't start. On native Windows in strict sandbox mode, it [refuses PowerShell commands](/docs/en/sandbox-admin-config#plan-for-native-windows) other than some excluded ones
* **Default**: `false`

This turns the sandbox on for managed machines and sets `failIfUnavailable` to `true`:

```json managed-settings.json theme={null}
{
  "sandbox": {
    "enabled": true,
    "failIfUnavailable": true
  }
}
```

### `sandbox.autoAllowBashIfSandboxed`

Let Claude Code run sandboxed Bash commands without a permission prompt. Commands that can't run in the sandbox still go through the regular permission flow. Outside plan mode and auto mode, sandboxed commands can skip a bare `Bash` ask rule. To set this key to `true` in managed settings, add it to the `sandbox` block of your [highest-ranked managed source](/docs/en/managed-settings#how-claude-code-combines-managed-sources).

* **Scope**: [`Any file`](#scopes)
* **Type**: Boolean
  * `true`: Claude Code runs most sandboxed Bash commands without a permission prompt, as [Auto-allow mode](/docs/en/sandbox-setup#auto-allow-mode) describes; `CLAUDE_CODE_SUBPROCESS_ENV_SCRUB` turns auto-allow off
  * `false`: sandboxed commands go through the regular permission flow, so your allow rules and permission mode decide. The `/sandbox` **Mode** tab calls this regular permissions mode
* **Default**: `false`. Before v2.1.324, the default was `true`

To keep the sandbox on and run sandboxed commands without a permission prompt, set both keys in your `sandbox` block:

```json settings.json theme={null}
{
  "sandbox": {
    "enabled": true,
    "autoAllowBashIfSandboxed": true
  }
}
```

In Claude Code v2.1.345 and later, the setting doesn't approve commands in [auto mode](/docs/en/permission-modes#eliminate-prompts-with-auto-mode). If [`permissions.blockReadsOutsideWorkingDirectories`](#permissions-blockreadsoutsideworkingdirectories) is also on, the `sandbox.autoAllowBashIfSandboxed` setting can change [whether you or the auto mode classifier reviews](/docs/en/permission-modes#actions-no-mode-auto-approves) a command that reads outside your working directories.

### `sandbox.excludedCommands`

Name commands that Claude Code runs outside the sandbox, such as tools that don't work under it. Each entry uses the same syntax as the content of a `Bash(...)` [permission rule](/docs/en/permissions#permission-rule-syntax): an exact command, a prefix such as `docker *`, or a wildcard pattern. A pattern with no wildcard is an exact match, so `docker` matches only `docker` with no arguments.

Your entries take a Bash call out of the sandbox only when they cover every command in it, and some call shapes stay sandboxed even then. A `docker *` entry alone doesn't take `npm ci && docker build .` out of the sandbox.

* **Scope**: [`Any file`](#scopes). Entries combine into one list. Claude Code ignores entries in `.claude/settings.json` and `.claude/settings.local.json` when [certain managed or `--settings` keys](/docs/en/sandbox-admin-config#repository-settings-under-an-admin-required-sandbox) are set. On Linux and WSL2, it ignores the whole list while [`CLAUDE_CODE_SUBPROCESS_ENV_SCRUB`](/docs/en/env-vars#variables) is set to `1`.
* **Type**: array of command patterns
* **Default**: unset, so no command is excluded

```json settings.json theme={null}
{
  "sandbox": {
    "excludedCommands": ["docker compose *"]
  }
}
```

Claude Code can keep a Bash call sandboxed when it has one of these shapes, among others:

* A full path or a `make` target, such as `/usr/local/bin/docker ps` or `make up`, under a `docker *` entry
* A command starting with `sudo`, `eval`, `xargs`, or `unshare`
* A `cd`, `pushd`, or `popd`, wherever it appears in the call
* A command substitution, a subshell, or a control-flow block such as `if` or `for`
* A redirection, such as `docker build . > build.log` or a `<<EOF` heredoc, other than one that only duplicates a file descriptor, as `2>&1` does
* A command name that comes from a variable
* A `git clone`, `git init`, `git worktree add`, `git worktree move`, or `git bundle create` with a path argument that is absolute, starts with `~`, or contains a `..` segment

For example, `cd build && docker compose up` stays sandboxed under a `docker *` entry, and adding a `cd` entry doesn't change that. Under a `git *` entry, `git clone <url> vendor/lib` runs outside the sandbox, but `git clone <url> ~/tools` stays sandboxed. A clone writes a whole tree of files, possibly executable ones, wherever its destination path points.

Excluded commands still go through the regular permission flow. The `excludedCommands` list isn't a security boundary: an excluded command [can run unsandboxed](/docs/en/sandbox-setup#run-commands-outside-the-sandbox-with-excludedcommands), with the same access to files, credentials, and hosts that you have. When a tool only needs to write somewhere specific, [`filesystem.allowWrite`](#sandbox-filesystem-allowwrite) keeps it sandboxed.

### `sandbox.allowUnsandboxedCommands`

Let Claude retry a command outside the sandbox with the `dangerouslyDisableSandbox` parameter, such as after the sandbox blocks it. To turn off these retries from `/sandbox`, select **Strict sandbox mode** on the **Overrides** tab.

* **Scope**: [`Any file`](#scopes). If you set `false` in user settings, `--settings`, or managed settings, it overrides a project's `true`. For user settings, this requires v2.1.285 or later. With `false` in managed settings or `--settings`, Claude Code can also [ignore some repository settings](/docs/en/sandbox-admin-config#repository-settings-under-an-admin-required-sandbox).
* **Type**: Boolean
  * `true`: Claude can retry a command outside the sandbox with the `dangerouslyDisableSandbox` parameter
  * `false`: Claude Code ignores the `dangerouslyDisableSandbox` parameter when the value in effect comes from user settings, `--settings`, or managed settings. By default, the same applies when the value in effect comes from a project or local file. While the sandbox is running, commands that Claude runs are then sandboxed unless they match an [`excludedCommands`](#sandbox-excludedcommands) entry
* **Default**: `true`

[Whether you see a prompt for a retry](/docs/en/sandbox-setup#the-unsandboxed-retry-escape-hatch) depends on your permission mode and permission rules. To be prompted on Bash retries in auto mode and `bypassPermissions` mode, add an [ask rule](/docs/en/permissions#match-by-input-parameter) for `Bash(dangerouslyDisableSandbox:true)`.

This turns on strict sandbox mode in managed settings:

```json managed-settings.json theme={null}
{
  "sandbox": {
    "enabled": true,
    "allowUnsandboxedCommands": false
  }
}
```

Commands you type at the [`!` shell-mode prompt](/docs/en/interactive-mode#shell-mode-with-prefix) run [outside the sandbox](/docs/en/sandbox-reference#what-runs-outside-the-sandbox) in most sessions, whether `allowUnsandboxedCommands` is `true` or `false`.

When you set this key to `false` and `sandbox.enabled` to `true` in managed settings, Claude's iOS Simulator tools can be off on Claude Desktop v5.1231.0 or later. To find out when the tools are off and how to turn them back on, see [Keep simulator tools on with a required sandbox](/docs/en/desktop-ios-simulator#keep-simulator-tools-on-with-a-required-sandbox).

### `sandbox.filesystem`

Control which paths sandboxed commands can read and write. By default they can read most of the filesystem, including credential files that aren't [hidden by default](/docs/en/sandbox-reference#credentials-hidden-by-default), and write to paths such as these:

* The working directory and the per-user temp directory
* Directories you add with `--add-dir`, `/add-dir`, or `permissions.additionalDirectories`
* `/tmp/claude`

Widen or narrow that access with the arrays of paths under **Type**, or turn filesystem isolation off with the `disabled` key.

* **Scope**: [`Any file`](#scopes)
* **Type**: object with `allowWrite`, `denyWrite`, `denyRead`, `allowRead`, and `ask` arrays, plus the `allowManagedReadPathsOnly` and `disabled` Booleans
* **Default**: unset, so the default read and write limits apply

This example lets sandboxed commands write to a build directory and your kubeconfig, and hides your PostgreSQL password file:

```json settings.json theme={null}
{
  "sandbox": {
    "filesystem": {
      "allowWrite": ["/tmp/build", "~/.kube"],
      "denyRead": ["~/.pgpass"]
    }
  }
}
```

Claude Code enforces these lists at the OS sandbox boundary, so they apply to every subprocess a sandboxed command starts, such as `kubectl`, `terraform`, or `npm`. Claude Code adds [permission rules](/docs/en/sandboxing#permission-rules) in your settings to the same lists: `Edit` allow and deny rules to `allowWrite` and `denyWrite`, `Read` deny rules to `denyRead`, and `WebFetch(domain:...)` allow and deny rules to the [`network`](#sandbox-network) domain lists.

Claude Code merges these lists across the settings files the session loads, apart from locked and excluded sources:

* **Managed-only locks**: the [`allowManagedReadPathsOnly`](#sandbox-filesystem-allowmanagedreadpathsonly) setting limits `allowRead` to entries from managed settings, and [`allowManagedDomainsOnly`](#sandbox-network-allowmanageddomainsonly) does the same for allowed domains
* **Repository entries**: if you set `allowManagedDomainsOnly` to `true`, or set `allowUnsandboxedCommands` to `false` in managed settings or `--settings`, Claude Code can [ignore some entries](/docs/en/sandbox-admin-config#repository-settings-under-an-admin-required-sandbox) in a repository's settings files
* **Excluded sources**: if you exclude a source with [`--setting-sources`](/docs/en/cli-reference) or the Agent SDK's [`settingSources`](/docs/en/agent-sdk/claude-code-features#control-filesystem-settings-with-settingsources) option, its `filesystem` entries, `Edit` rules, and `Read` deny rules don't apply to the sandbox

When you edit a list during a session, Claude Code [applies the change to the running session](/docs/en/settings#when-edits-take-effect).

#### Sandbox path prefixes

Paths in the `sandbox.filesystem` lists and in [`credentials.files`](#sandbox-credentials-files) resolve by their prefix:

| Prefix | Meaning | Example |
| :- | :- | :- |
| `/` | Absolute path from filesystem root | `/tmp/build` stays `/tmp/build` |
| `~/` | Relative to home directory | `~/.kube` becomes `$HOME/.kube` |
| `./` or no prefix | Relative to the project root for project settings, or to `~/.claude` for user settings | `./output` in `.claude/settings.json` resolves to `<project-root>/output` |

The `//path` prefix for absolute paths also works. If you use single-slash `/path` expecting project-relative resolution, switch to `./path`. This syntax differs from [Read and Edit permission rules](/docs/en/permissions#read-and-edit), which use `//path` for absolute and `/path` for project-relative: sandbox filesystem paths use standard conventions, so `/tmp/build` is an absolute path.

In the `sandbox.filesystem` lists, Claude Code strips a trailing slash from a directory path, so `~/.aws` and `~/.aws/` match the same directory.

##### Where wildcards work in sandbox paths

The wildcards `*`, `?`, and `**` work in the following path lists on macOS and in fewer places on Linux and WSL2:

| `sandbox.filesystem` list | What works on Linux and WSL2 | Example that doesn't work on Linux and WSL2 | What to write instead |
| :- | :- | :- | :- |
| `denyRead`, `allowRead`, and [`ask`](#sandbox-filesystem-ask) for reads | A trailing `/**` works, so `~/build/**` covers the same directory as `~/build`. Any other wildcard works only after the first directory name of the entry's [full path](#sandbox-path-prefixes). | `/**/*.pem` in `denyRead` covers nothing, so it blocks no reads | `/srv/**/*.pem`, with one entry for each top-level directory |
| `allowWrite`, `denyWrite`, and `ask` for writes | Only a trailing `/**` works, so `~/build/**` covers the same directory as `~/build` | `./src/*` covers only a file or directory in `src` that is itself named `*`, and nothing when there is none | `./src`, which covers everything under `src`, or one entry for each path |

In `~/keys/*.pem`, the wildcard comes after the first directory name, which is `home` for a home directory of `/home/alice`:

```text theme={null}
~/keys/*.pem              the entry
/home/alice/keys/*.pem    its full path
 ^^^^                     the first directory name, home
```

On Linux and WSL2, the **Config** tab of `/sandbox` in a session warns about `Edit` permission rules that contain a wildcard other than a trailing `/**`. Those wildcards don't work for sandboxed commands. Add each path the rule should cover, or the directory that holds them, to `allowWrite` for an allow rule or `denyWrite` for a deny rule.

##### Directory names with brackets, braces, or parentheses

To allow or block a directory whose name contains brackets, write the name as it is, such as `./app/[slug]`. In that entry, `[slug]` is the directory's real name, brackets included:

```text theme={null}
app/
└── [slug]/
    └── page.tsx
```

That entry covers everything under the directory, so leave off a trailing `/**`. On macOS and on Linux and WSL2, the `app/[slug]` directory has to exist when the sandboxed command starts.

* **Brackets such as `[slug]`**: in every list on macOS, and in `denyRead` and `allowRead` on Linux and WSL2, the brackets in `./app/[slug]` are also a pattern. The entry then also matches any path under `app` named with one character from `slug`, such as `app/s` or `app/g`. With that entry in `allowRead`, or in `allowWrite` on macOS, sandboxed commands can reach those paths as well. Rename any they shouldn't reach.
* **Brackets such as `[user-id]` or `[post-id]`, where the hyphen's left character sorts after its right**: `./app/[user-id]` covers only the directory with exactly that name, in every list on every platform.
* **Braces and parentheses**: these are ordinary characters, so `~/data/{keys,tokens}` covers one directory named `{keys,tokens}`, not two alternatives. To cover `~/data/keys` and `~/data/tokens`, add each as its own entry.

### `sandbox.filesystem.allowWrite`

Add paths where sandboxed commands can write, beyond the working directory, the per-user temp directory, and the directories you've added with `--add-dir`, `/add-dir`, or `permissions.additionalDirectories`. Use it when a subprocess such as `kubectl` or a build tool needs to write outside the project.

Avoid directories on `$PATH`, system configuration, and shell startup files, because code written there can run outside the sandbox later.

* **Scope**: [`Any file`](#scopes), with [limits on project and local settings](/docs/en/sandbox-admin-config#repository-settings-under-an-admin-required-sandbox)
* **Type**: array of path strings, using the [sandbox path prefixes](#sandbox-path-prefixes)
* **Default**: unset, so sandboxed commands have the [default write access](#sandbox-filesystem)

This lets a build write under `/tmp/build` and lets `kubectl` update your kubeconfig:

```json settings.json theme={null}
{
  "sandbox": {
    "filesystem": {
      "allowWrite": ["/tmp/build", "~/.kube"]
    }
  }
}
```

On Linux and WSL2, an entry for a path that doesn't exist yet has no effect, so create the path first. To change a file at a [protected path](/docs/en/sandbox-reference#protected-paths), edit it yourself.

Claude Code merges this key's entries across the settings files that the session loads, and adds the paths from `Edit(...)` allow rules that [apply to the sandbox](/docs/en/sandbox-reference#permission-rules).

A stricter setting can make Claude Code ignore the entries in a repository's settings, for example:

* The [`permissions.blockReadsOutsideWorkingDirectories`](#sandboxed-commands-under-the-block) setting, when it covers sandboxed commands. Claude Code then ignores the repository's `Edit(...)` rule paths too.
* [Certain keys](/docs/en/sandbox-admin-config#repository-settings-under-an-admin-required-sandbox) or a read deny, such as a `denyRead` entry, in managed settings or `--settings`.

### `sandbox.filesystem.denyWrite`

Block sandboxed commands from writing to specific paths, including paths inside a directory that is otherwise writable.

* **Scope**: [`Any file`](#scopes)
* **Type**: array of path strings, using the [sandbox path prefixes](#sandbox-path-prefixes)
* **Default**: unset

This keeps sandboxed commands from changing system configuration or installing binaries:

```json settings.json theme={null}
{
  "sandbox": {
    "filesystem": {
      "denyWrite": ["/etc", "/usr/local/bin"]
    }
  }
}
```

Claude Code merges entries across every settings scope the session loads.

### `sandbox.filesystem.denyRead`

Block sandboxed commands from reading specific paths, such as credential files that the default read policy would otherwise expose. To protect a credential file and keep it usable through the sandbox proxy, see [`sandbox.credentials`](#sandbox-credentials) instead.

* **Scope**: [`Any file`](#scopes)
* **Type**: array of path strings, using the [sandbox path prefixes](#sandbox-path-prefixes)
* **Default**: unset, so sandboxed commands keep the [default read access](/docs/en/sandbox-reference#filesystem-isolation), which excludes [common credential locations](/docs/en/sandbox-reference#credentials-hidden-by-default)

```json settings.json theme={null}
{
  "sandbox": {
    "filesystem": {
      "denyRead": ["~/.pgpass"]
    }
  }
}
```

Claude Code merges entries across every settings scope the session loads. When [`filesystem.disabled`](#sandbox-filesystem-disabled) is `true`, Claude Code doesn't enforce these entries. On Linux and WSL2, your working directory and the paths you grant write access to stay readable if they're at or inside a listed path.

### `sandbox.filesystem.allowRead`

Re-open reading for specific paths inside a region that [`denyRead`](#sandbox-filesystem-denyread) blocks or that's [hidden by default](/docs/en/sandbox-reference#credentials-hidden-by-default). An exact or wildcard `denyRead` entry stays blocked inside a broader `allowRead` directory.

When a wildcard `denyRead` entry such as `~/**/.env` matches a directory, Claude Code blocks reads of its contents as well.

* **Scope**: [`Any file`](#scopes), with [limits on project and local settings](/docs/en/sandbox-admin-config#repository-settings-under-an-admin-required-sandbox). In project or local settings, Claude Code ignores an entry for a credential location that's [hidden by default](/docs/en/sandbox-reference#credentials-hidden-by-default) or for a path inside one.
* **Type**: array of path strings, using the [sandbox path prefixes](#sandbox-path-prefixes)
* **Default**: unset

In project settings, this example limits what sandboxed commands can read in your home directory and keeps the project readable:

```json settings.json theme={null}
{
  "sandbox": {
    "filesystem": {
      "denyRead": ["~/"],
      "allowRead": ["."]
    }
  }
}
```

Claude Code resolves a `.` entry to the project root in project settings and to `~/.claude` in user settings. Claude Code merges entries across the settings files the session loads unless [`allowManagedReadPathsOnly`](#sandbox-filesystem-allowmanagedreadpathsonly) is set, and excludes entries from repository settings while the [`permissions.blockReadsOutsideWorkingDirectories`](#sandboxed-commands-under-the-block) setting covers sandboxed commands.

Claude Code can also exclude a repository's `allowRead` entries in these cases:

* Managed settings or `--settings` include [certain keys](/docs/en/sandbox-admin-config#repository-settings-under-an-admin-required-sandbox) or a read deny, such as a `denyRead` entry.
* An [`ask`](#sandbox-filesystem-ask) entry in your user settings blocks reads. Claude Code then excludes some entries, such as those at or inside the blocked path.

### `sandbox.filesystem.ask`

List paths that you want to approve before sandboxed commands use them. If a blocked command's error names the path, you see a permission prompt after Claude finishes responding. Requires Claude Code v2.1.354 or later.

* **Scope**: [`Any file`](#scopes)
* **Type**: array of path strings, using the [sandbox path prefixes](#sandbox-path-prefixes), or objects with a `path` field and these optional fields:
  * `access`: `"write"` to block only writes
  * `reason`: text to show in the permission prompt, ignored in project and local settings
  * `yesLasts`: `"session"` to remove the choice to save your approval for later sessions
* **Default**: unset

This example for your user settings blocks access to `~/Notes` and write access to `~/Reports` until you allow each path:

```json settings.json theme={null}
{
  "sandbox": {
    "filesystem": {
      "ask": [
        "~/Notes",
        { "path": "~/Reports", "access": "write", "yesLasts": "session" }
      ]
    }
  }
}
```

Your approval lasts for the current session. If the permission prompt offers **always**, choose it to save an allow rule that you can delete in [`/permissions`](/docs/en/permissions#manage-permissions). What your approval allows depends on where the entry is:

* **User settings, managed settings, or `--settings`**: reads, plus writes as with [`allowWrite`](#sandbox-filesystem-allowwrite)
* **Project or local settings**: the access that commands would have without the entry

Access to a listed path doesn't depend on your approval in these cases:

* **Not blocked**: cases include Claude's [file tools](/docs/en/permissions#read-and-edit), [commands outside the sandbox](/docs/en/sandbox-reference#what-runs-outside-the-sandbox), and reads that an applied [`allowRead`](#sandbox-filesystem-allowread) entry at or inside the path allows
* **Readable on Linux and WSL2**: the session's starting folder or an added [working directory](/docs/en/permissions#working-directories), if it's at or inside the path
* **Still blocked after you approve**: access that [`denyRead`](#sandbox-filesystem-denyread) and [`denyWrite`](#sandbox-filesystem-denywrite) entries or `Read` and `Edit` deny rules block
* **Blocked with no permission prompt**: cases include `claude -p` runs and entries from the [Enterprise Admin Console](https://claude.com/docs/third-party/claude-desktop/admin-console-claude-code) or [parent settings](/docs/en/managed-settings#let-an-embedding-host-add-policy)

### `sandbox.filesystem.allowManagedReadPathsOnly`

Honor only the [`allowRead`](#sandbox-filesystem-allowread) entries that come from managed settings. Claude Code still merges `denyRead` entries from every settings scope the session loads. If your organization sets Claude Desktop's [`allowedWorkspaceFolders`](https://claude.com/docs/third-party/claude-desktop/configuration#allowedworkspacefolders) policy, Desktop turns this key on in the [settings it passes to Claude Code](/docs/en/managed-settings#let-an-embedding-host-add-policy).

* **Scope**: [`Managed`](#scopes)
* **Type**: Boolean
  * `true`: Claude Code honors only the `allowRead` entries from managed settings
  * `false`: `allowRead` entries from other settings files can merge in
* **Default**: `false`

This example limits what sandboxed commands can read in the home directory, re-opens `~/work`, and ignores `allowRead` entries from other settings files:

```json managed-settings.json theme={null}
{
  "sandbox": {
    "filesystem": {
      "denyRead": ["~/"],
      "allowRead": ["~/work"],
      "allowManagedReadPathsOnly": true
    }
  }
}
```

See [Limit which sandbox settings developers can change](/docs/en/sandbox-admin-config#keep-developers-from-widening-the-policy).

### `sandbox.filesystem.disabled`

Skip filesystem isolation while keeping network isolation. Sandboxed commands get unrestricted read and write access to the host filesystem.

> [!WARNING]
>
> With this key on, sandboxed commands can write anywhere you can, including shell startup files, executables on `$PATH`, and `~/.claude/settings.json`, and so widen their own access. That risk remains when the [`allowManagedDomainsOnly`](#sandbox-network-allowmanageddomainsonly) setting is on. Use this key only for workloads you trust.

* **Scope**: [`User or managed`](#scopes). Claude Code ignores a `true` in user settings or `--settings` when managed settings do any of these:

  * Set this key to `false`
  * Set another `sandbox.filesystem` key
  * List a `sandbox.credentials.files` entry with `"mode": "deny"`
  * Set [`sandbox.credentials.preset`](#sandbox-credentials-preset) to `"standard"`

  Valid `mask` entries, `envVars` entries, and `Read` or `Edit` deny rules don't lock this key.
* **Type**: Boolean
  * `true`: Claude Code skips filesystem isolation and keeps network isolation. Some filesystem limits still apply while [`CLAUDE_CODE_SUBPROCESS_ENV_SCRUB`](/docs/en/env-vars#what-the-subprocess-environment-scrub-removes) is set to `1`
  * `false`: filesystem isolation stays on
* **Default**: `false`, so filesystem isolation stays on

This leaves the filesystem open and [pre-allows](#sandbox-network-alloweddomains) GitHub and npm:

```json settings.json theme={null}
{
  "sandbox": {
    "enabled": true,
    "filesystem": {
      "disabled": true
    },
    "network": {
      "allowedDomains": ["github.com", "*.npmjs.org"]
    }
  }
}
```

With filesystem isolation off, Claude Code doesn't enforce the following limits:

* `denyRead`, `denyWrite`, and [`ask`](#sandbox-filesystem-ask) entries
* Deny entries in `credentials.files`, including `mask` entries that fell back to denying
* The list of [locations hidden by default](/docs/en/sandbox-reference#credentials-hidden-by-default)

`credentials.envVars` entries and applied `mask` entries keep working.

### `sandbox.ignoreViolations`

Silence sandbox violation reports for paths you expect a command to probe and be refused, such as a tool that checks `/etc/hosts` on startup, so those denials don't show up as violations or in what Claude sees. The sandbox still blocks the access; only the report is suppressed. Keys are substrings to match against the command, with `*` matching every command, and values are substrings of the violation to ignore for that command, such as a filesystem path.

* **Scope**: [`Any file`](#scopes), with [limits on project and local settings](/docs/en/sandbox-admin-config#repository-settings-under-an-admin-required-sandbox)
* **Type**: object mapping a command substring to an array of violation substrings, usually paths
* **Default**: unset, so every violation is reported

```json settings.json theme={null}
{
  "sandbox": {
    "ignoreViolations": {
      "*": ["/etc/hosts"]
    }
  }
}
```

### `sandbox.enableWeakerNestedSandbox`

Run the Linux sandbox inside an unprivileged Docker container, where bubblewrap can't mount a fresh `/proc`. Instead the inner sandbox bind-mounts the container's existing `/proc`, which exposes process information that a fresh mount would hide. This reduces security; use it only when the outer container already provides the isolation you need.

* **Scope**: [`Any file`](#scopes), with [limits on project and local settings](/docs/en/sandbox-admin-config#repository-settings-under-an-admin-required-sandbox)
* **Type**: Boolean
  * `true`: the inner sandbox bind-mounts the container's existing `/proc` instead of mounting a fresh one
  * `false`: the sandbox mounts a fresh `/proc`, which doesn't work in an unprivileged Docker container
* **Default**: `false`

```json settings.json theme={null}
{
  "sandbox": {
    "enabled": true,
    "enableWeakerNestedSandbox": true
  }
}
```

Linux and WSL2 only. See [`Can't mount proc on /newroot/proc`](/docs/en/sandbox-troubleshooting#bubblewrap-fails-to-start-inside-a-container).

### `sandbox.enableWeakerNetworkIsolation`

Let sandboxed commands on macOS reach the system TLS trust service, `com.apple.trustd.agent`. Go-based tools such as `gh`, `gcloud`, and `terraform` need it to verify TLS certificates when you use [`network.httpProxyPort`](#sandbox-network-httpproxyport) with a MITM proxy and a custom CA. This reduces security by opening a potential data exfiltration path through the trust service.

* **Scope**: [`Any file`](#scopes), with [limits on project and local settings](/docs/en/sandbox-admin-config#repository-settings-under-an-admin-required-sandbox)
* **Type**: Boolean
  * `true`: sandboxed commands on macOS can reach `com.apple.trustd.agent`
  * `false`: sandboxed commands on macOS can't reach the system TLS trust service
* **Default**: `false`

```json settings.json theme={null}
{
  "sandbox": {
    "enabled": true,
    "enableWeakerNetworkIsolation": true
  }
}
```

If you don't use a MITM proxy, list the failing tools in [`excludedCommands`](#sandbox-excludedcommands) instead; see [TLS verification failures on macOS](/docs/en/sandbox-troubleshooting#go-based-clis-fail-tls-verification-on-macos).

### `sandbox.allowAppleEvents`

Let sandboxed commands on macOS send Apple Events, which `open`, `osascript`, and tools that open URLs in a browser need; without it they fail with error `-600`. With this key on, sandboxed commands can launch other applications unsandboxed with no user prompt. They can also send AppleScript commands to running applications such as Terminal, subject to the per-app macOS automation-consent prompt (TCC).

* **Scope**: [`User or managed`](#scopes)
* **Type**: Boolean
  * `true`: sandboxed commands on macOS can send Apple Events
  * `false`: sandboxed commands on macOS can't send Apple Events, so `open` and `osascript` fail with error `-600`
* **Default**: `false`

```json settings.json theme={null}
{
  "sandbox": {
    "enabled": true,
    "allowAppleEvents": true
  }
}
```

To run one such tool outside the sandbox, add a pattern such as `open *` to the [`excludedCommands`](#sandbox-excludedcommands) setting instead.

An excluded `open` command can launch any file or app, including one Claude wrote.

### `sandbox.allowNestedUserNamespaces`

Let sandboxed commands on Linux and WSL2 create user namespaces, which Chromium's and Electron's own sandbox, a nested bubblewrap, and `unshare` need. If you set this key to `true`, you loosen Bash sandboxing: code from a sandboxed command can end up running outside the sandbox. For rootless Podman or Buildah, use [`excludedCommands`](#sandbox-excludedcommands) instead, because the sandbox stops them in other ways too. Requires Claude Code v2.1.305 or later.

* **Scope**: [`User or managed`](#scopes). A `true` counts from `~/.claude/settings.json`, JSON passed with `--settings`, or [managed settings](/docs/en/managed-settings). Claude Code ignores a `true` in a project's `.claude/settings.json` or `.claude/settings.local.json`. In a session with [`CLAUDE_CODE_SUBPROCESS_ENV_SCRUB`](/docs/en/env-vars#variables) set to `1`, Claude Code ignores a `true` from every source. A `false` counts from any file, by [settings precedence](/docs/en/settings#settings-precedence).
* **Type**: Boolean
  * `true`: sandboxed commands can create user namespaces
  * `false`: this key allows nothing extra, and the sandbox's default applies
* **Default**: `false`

```json settings.json theme={null}
{
  "sandbox": {
    "enabled": true,
    "allowNestedUserNamespaces": true
  }
}
```

Don't rely on any of the sandbox's restrictions, including [protected paths](/docs/en/sandbox-reference#protected-paths) and [`credentials.files`](#sandbox-credentials-files) entries, to stop a malicious command. In [auto-allow mode](/docs/en/sandbox-setup#auto-allow-mode), that command can run without a permission prompt. If your organization has a security team, check with them before you turn the key on.

To find the fix for your tool, see [Chromium or rootless Podman fails on Linux](/docs/en/sandbox-troubleshooting#chromium-or-rootless-podman-fails-inside-the-sandbox-on-linux).

### `sandbox.allowNewRepositories`

Let sandboxed commands on macOS clone or create a Git repository in a new folder up to two levels inside your working directory, such as `lib` or `vendor/lib`. A path that starts with a dot, such as `.build/lib`, stays blocked. Turning this key on weakens the sandbox. Requires Claude Code v2.1.346 or later.

* **Scope**: [`User or managed`](#scopes)
* **Type**: Boolean
  * `true`: sandboxed commands on macOS can clone or create a repository in a new folder
  * `false`: on macOS, a sandboxed `git clone` into a new folder in your working directory can fail with `Operation not permitted`
* **Default**: `false`

```json settings.json theme={null}
{
  "sandbox": {
    "enabled": true,
    "allowNewRepositories": true
  }
}
```

### `sandbox.ripgrep`

Point the sandbox at a ripgrep binary of your own instead of the one Claude Code uses, for example when your platform needs a differently built `rg`.

* **Scope**: [`User or managed`](#scopes)
* **Type**: object with `command`, the path to the ripgrep binary, and optional `args`, an array of arguments to prepend
* **Default**: unset, so the sandbox uses the same ripgrep binary as Claude Code. That is the bundled binary unless you set [`USE_BUILTIN_RIPGREP`](/docs/en/env-vars) to `0`

```json settings.json theme={null}
{
  "sandbox": {
    "ripgrep": {
      "command": "/usr/local/bin/rg"
    }
  }
}
```

### `sandbox.bwrapPath`

Point the sandbox at a bubblewrap binary installed outside `PATH`, such as a vendored copy on an air-gapped host. Claude Code uses the path both for the startup dependency check and when it wraps each sandboxed command.

* **Scope**: [`Managed`](#scopes)
* **Type**: string, an absolute path; Claude Code drops a relative path and falls back to `PATH` lookup
* **Default**: unset, so Claude Code finds `bwrap` on `PATH`

```json managed-settings.json theme={null}
{
  "sandbox": {
    "enabled": true,
    "bwrapPath": "/opt/admin/bwrap"
  }
}
```

Linux and WSL2 only.

### `sandbox.socatPath`

Point the sandbox network proxy at a `socat` binary installed outside `PATH`.

* **Scope**: [`Managed`](#scopes)
* **Type**: string, an absolute path; Claude Code drops a relative path and falls back to `PATH` lookup
* **Default**: unset, so Claude Code finds `socat` on `PATH`

```json managed-settings.json theme={null}
{
  "sandbox": {
    "enabled": true,
    "socatPath": "/opt/admin/socat"
  }
}
```

Linux and WSL2 only.

### `sandbox.credentials`

Declare the credential files and environment variables to [protect from sandboxed commands](/docs/en/sandbox-setup#protect-credentials). Each entry names a file `path` or a variable `name`, plus a `mode`. `deny` hides a file's contents, or removes a variable from the environment Claude Code starts sandboxed commands with. `mask` replaces the value with a placeholder while the sandbox proxy substitutes the real value on outbound requests.

Claude Code also hides common credential locations by default. The [`preset`](#sandbox-credentials-preset) key controls that list.

* **Scope**: [`Any file`](#scopes). Claude Code honors `mask` entries, `allowPlaintextInject`, `awsPairs`, and `sigv4` only from user settings, managed settings, and the `--settings` flag. The `preset` key has [its own scope](#sandbox-credentials-preset).
* **Type**: object with `preset`, `files`, `envVars`, `allowPlaintextInject`, `awsPairs`, and `sigv4`
* **Default**: unset, so only the [locations hidden by default](/docs/en/sandbox-reference#credentials-hidden-by-default) are protected

This denies your PostgreSQL password file and the `GITHUB_TOKEN` variable:

```json settings.json theme={null}
{
  "sandbox": {
    "credentials": {
      "files": [{ "path": "~/.pgpass", "mode": "deny" }],
      "envVars": [{ "name": "GITHUB_TOKEN", "mode": "deny" }]
    }
  }
}
```

The `deny` file protection is part of the filesystem layer, so it doesn't apply when you [disable filesystem isolation](#sandbox-filesystem-disabled); `envVars` entries still do.

If you exclude a settings source with [`--setting-sources`](/docs/en/cli-reference#cli-flags), some or all of its entries stop applying:

* **Project or local settings**: none of the entries apply
* **User settings**: `deny` entries still apply and file masks become read blocks, but variable masks are dropped, so commands see the real value

#### Invalid credential entries in managed settings

When a managed `sandbox.credentials` entry fails validation, Claude Code keeps protecting the credential where it can:

* An entry in `files` or `envVars` that still has a valid `path` or `name` and a `mode` of `mask` or `deny` is degraded to `deny` until you fix it. An `extract` pattern with no capturing group is one example. A degraded `files` entry locks [`filesystem.disabled`](#sandbox-filesystem-disabled) like an explicit `deny` entry, and isn't enforced if managed settings turn filesystem isolation off.
* An entry with an unknown `mode` or an invalid `path` or `name` is stripped.
* Each case warns; whether an entry is degraded or stripped, the remaining valid entries are still enforced.

For the other managed keys with per-field handling, see [Invalid entries in managed settings](/docs/en/managed-settings#invalid-entries-in-managed-settings).

### `sandbox.credentials.preset`

Choose whether sandboxed commands can read common credential locations, such as `~/.ssh` and `~/.aws`. [Credentials hidden by default](/docs/en/sandbox-reference#credentials-hidden-by-default), in the Bash sandboxing reference, lists them. Requires Claude Code v2.1.341 or later.

* **Scope**: [`User or managed`](#scopes)
* **Type**: string
  * `"standard"`: hides the locations. [`filesystem.allowRead`](#sandbox-filesystem-allowread) can open one again
  * `"none"`: leaves them readable
* **Default**: `"standard"`. [Some Claude Desktop sessions](/docs/en/sandbox-reference#hidden-credentials-in-claude-desktop) leave the locations readable even if you set `"standard"`.

This example leaves the locations readable, including Claude Code's sign-in token files:

```json ~/.claude/settings.json theme={null}
{
  "sandbox": {
    "credentials": {
      "preset": "none"
    }
  }
}
```

When managed settings set `"standard"`, only managed settings can turn on [`filesystem.disabled`](#sandbox-filesystem-disabled).

When the [`filesystem.allowManagedReadPathsOnly`](#sandbox-filesystem-allowmanagedreadpathsonly) setting is on, Claude Code honors `"none"` only from managed settings.

### `sandbox.credentials.files`

Protect credential files or directories from sandboxed commands. With `"mode": "deny"`, Claude Code blocks reads of the path inside the sandbox. With `"mode": "mask"`, sandboxed commands on Linux and WSL2 read a sentinel copy of the file. The sandbox proxy substitutes the real value on outbound requests. On macOS the file is unreadable inside the sandbox instead.

On Linux and WSL2, if you mask a file in a directory that's [hidden by default](/docs/en/sandbox-reference#credentials-hidden-by-default), the rest of that directory can become readable.

* **Scope**: [`Any file`](#scopes). Claude Code drops `mask` entries from project `.claude/settings.json` and local `.claude/settings.local.json`.
* **Type**: array of objects, each with `path` and a `mode` of `"deny"` or `"mask"`, plus the optional [mask fields for files](#mask-fields-for-files)
* **Default**: unset

This hides your PostgreSQL password file and masks the `gh` hosts file, substituting the real value on requests to `api.github.com`:

```json settings.json theme={null}
{
  "sandbox": {
    "credentials": {
      "files": [
        { "path": "~/.pgpass", "mode": "deny" },
        { "path": "~/.config/gh/hosts.yml", "mode": "mask", "injectHosts": ["api.github.com"] }
      ]
    },
    "network": {
      "tlsTerminate": {},
      "allowedDomains": ["api.github.com"]
    }
  }
}
```

Paths use the same [prefixes](#sandbox-path-prefixes) as the `sandbox.filesystem.*` settings, and Claude Code merges the arrays from every settings scope the session loads.

`mask` substitution runs only through the sandbox proxy, so set [`sandbox.network.tlsTerminate`](#sandbox-network-tlsterminate), or [`allowPlaintextInject`](#sandbox-credentials-allowplaintextinject) for plain-HTTP test networks. List each credential file individually: a `mask` entry falls back to `deny` for paths such as a glob, a file over 8 MiB, or a non-UTF-8 file. Claude Code accepts but ignores the `mask` fields on a `deny` entry.

#### Mask fields for files

A `mask` entry accepts these optional fields. Without `extract` or `decode`, Claude Code replaces the entire file content with one sentinel. On macOS with filesystem isolation on, Claude Code applies a `mask` entry as `deny` before `extract` or `decode` runs.

| Field | Type | What it does |
| :- | :- | :- |
| `extract` | string, a regular expression with at least one capturing group | Mask only the text captured by group 1 of each match, so the rest of the file stays parseable. With `decode` also set, Claude Code checks each capture as a possible JWT instead of replacing it outright |
| `onExtractNoMatch` | `"warn"`, `"deny"`, or `"error"`; default `"warn"` | What happens when `extract` or `decode` finds nothing to mask. `warn` leaves the real file readable inside the sandbox, so set `deny` if the pattern might miss. `deny` makes the file unreadable, and `error` stops sandbox setup until you fix the configuration. Claude Code treats `deny` as `error` when the read block wouldn't be enforced, because you [disable filesystem isolation](#sandbox-filesystem-disabled) or a [`sandbox.filesystem.allowRead`](#sandbox-filesystem-allowread) entry re-opens the path |
| `decode` | the string `"jwt"` | Find JSON Web Tokens (JWTs) in the file with a built-in pattern or `extract`, and replace each verified one with a structurally valid fake token that code can still decode. When no candidate verifies, `onExtractNoMatch` governs the outcome |
| `maskClaims` | array of strings, at least one claim name; requires `decode` | Mask only the named top-level payload claims inside each verified JWT and rebuild the token around the modified payload, so the other claims stay readable. When no named claim matches, `onExtractNoMatch` governs the outcome |
| `maskDuplicates` | Boolean, default `false` | Also replace verbatim copies of each masked value elsewhere in the file, such as a secret pasted into a comment. Claude Code matches raw substrings, so reserve it for long, high-entropy secrets. Consulted only when `extract` or `decode` is set |
| `injectHosts` | array of strings, each a host that [`sandbox.network.allowedDomains`](#sandbox-network-alloweddomains) also allows | Narrow the hosts where the sandbox proxy substitutes the real value. Set it on each entry, because otherwise the real value can go to any allowed host. Matching ignores ports |

This masks the `oauth_token` value and its copies in the `gh` hosts file, and makes the file unreadable if the pattern matches nothing:

```json settings.json theme={null}
{
  "sandbox": {
    "credentials": {
      "files": [
        {
          "path": "~/.config/gh/hosts.yml",
          "mode": "mask",
          "extract": "oauth_token:\\s*(\\S+)",
          "maskDuplicates": true,
          "onExtractNoMatch": "deny",
          "injectHosts": ["api.github.com"]
        }
      ]
    }
  }
}
```

### `sandbox.credentials.envVars`

Deny or mask environment variables for sandboxed commands. With `"mode": "deny"`, Claude Code removes the variable from the environment it starts sandboxed commands with. With `"mode": "mask"`, it sets the variable to a per-session sentinel value there. The sandbox proxy substitutes the real value on outbound requests, so tools such as `gh` and `npm` keep authenticating.

* **Scope**: [`Any file`](#scopes). Claude Code drops `mask` entries from project `.claude/settings.json` and local `.claude/settings.local.json`.
* **Type**: array of objects, each with `name` and a `mode` of `"deny"` or `"mask"`, plus the optional [mask fields for environment variables](#mask-fields-for-environment-variables)
* **Default**: unset, so no environment variables are protected

This denies the `NPM_TOKEN` variable and masks `GITHUB_TOKEN`, substituting the real value on requests to `api.github.com`:

```json settings.json theme={null}
{
  "sandbox": {
    "credentials": {
      "envVars": [
        { "name": "NPM_TOKEN", "mode": "deny" },
        { "name": "GITHUB_TOKEN", "mode": "mask", "injectHosts": ["api.github.com"] }
      ]
    },
    "network": {
      "tlsTerminate": {},
      "allowedDomains": ["api.github.com"]
    }
  }
}
```

The `name` must start with a letter or underscore and contain only letters, digits, and underscores. Claude Code merges the arrays from every settings scope the session loads, and applies `deny` when the same variable appears with both modes.

`mask` substitution runs only through the sandbox proxy, so set [`sandbox.network.tlsTerminate`](#sandbox-network-tlsterminate), or [`allowPlaintextInject`](#sandbox-credentials-allowplaintextinject) for plain-HTTP test networks. Claude Code accepts but ignores the `mask` fields on a `deny` entry.

#### Mask fields for environment variables

A `mask` entry accepts these optional fields. Without `extract` or `decode`, Claude Code replaces the entire value with one sentinel. `extract` and `decode` can't be combined on the same entry.

| Field | Type | What it does |
| :- | :- | :- |
| `extract` | string, a regular expression with at least one capturing group | Mask only the text captured by group 1 of each match, such as the password inside a `DATABASE_URL` connection string, so the rest of the value stays parseable |
| `onExtractNoMatch` | `"warn"`, `"deny"`, or `"error"`; default `"warn"`. On an entry with `decode`, only `"warn"` is accepted | What happens when `extract` matches nothing. `warn` passes the variable through unmasked, `deny` removes it from the environment sandboxed commands start with, and `error` stops sandbox setup until you fix the configuration |
| `decode` | the string `"jwt"` | Verify the whole value is a JWT and replace it with a structurally valid fake token that code can still decode. A value that doesn't verify passes through unmasked with a warning |
| `maskClaims` | array of strings, at least one claim name; requires `decode` | Mask only the named top-level payload claims inside the decoded JWT and rebuild the token around the modified payload, so the other claims stay readable. When no named claim matches, the variable passes through unmasked with a warning |
| `injectHosts` | array of strings, each a host that [`sandbox.network.allowedDomains`](#sandbox-network-alloweddomains) also allows | List the hosts where the sandbox proxy can substitute the real value. Without this field, the proxy can substitute most variables' real values on requests to any allowed host. Matching ignores ports. Write an IPv6 destination as the bare compressed address, such as `"::1"`, without brackets |

This masks only the password inside `DATABASE_URL`, unsets the variable if the pattern matches nothing, and masks a JWT in `SERVICE_JWT` while leaving every claim except `api_key` readable:

```json settings.json theme={null}
{
  "sandbox": {
    "credentials": {
      "envVars": [
        {
          "name": "DATABASE_URL",
          "mode": "mask",
          "extract": "://[^:]+:([^@]+)@",
          "onExtractNoMatch": "deny"
        },
        {
          "name": "SERVICE_JWT",
          "mode": "mask",
          "decode": "jwt",
          "maskClaims": ["api_key"]
        }
      ]
    }
  }
}
```

### `sandbox.credentials.allowPlaintextInject`

Allow `mask` substitution on plain HTTP requests as well as TLS-terminated HTTPS. On plain HTTP the upstream identity is unverified and the credential travels in cleartext, so leave this off outside trusted test networks.

* **Scope**: [`User or managed`](#scopes)
* **Type**: Boolean
  * `true`: Claude Code allows `mask` substitution on plain HTTP requests as well as TLS-terminated HTTPS
  * `false`: Claude Code allows `mask` substitution only on TLS-terminated HTTPS
* **Default**: `false`

```json settings.json theme={null}
{
  "sandbox": {
    "credentials": {
      "allowPlaintextInject": true
    }
  }
}
```

### `sandbox.credentials.awsPairs`

Group masked environment variables that form one AWS credential, so the sandbox proxy can re-sign SigV4 requests. If you mask only the secret key, requests fail at AWS. Claude Code links the conventional `AWS_ACCESS_KEY_ID`, `AWS_SECRET_ACCESS_KEY`, and `AWS_SESSION_TOKEN` trio automatically when you mask their whole values, so you need this key only for other names.

* **Scope**: [`User or managed`](#scopes)
* **Type**: array of objects, each with `accessKeyIdVar`, `secretAccessKeyVar`, and optionally `sessionTokenVar`, naming `sandbox.credentials.envVars` entries
* **Default**: unset, so only the conventional trio is paired

This links three custom-named variables into one AWS credential for re-signing:

```json settings.json theme={null}
{
  "sandbox": {
    "credentials": {
      "awsPairs": [
        {
          "accessKeyIdVar": "MY_KEY_ID",
          "secretAccessKeyVar": "MY_SECRET_KEY",
          "sessionTokenVar": "MY_SESSION_TOKEN"
        }
      ]
    }
  }
}
```

Each named variable must be a whole-value `mask` entry in [`sandbox.credentials.envVars`](#sandbox-credentials-envvars), without `extract` or `decode`, and can fill only one slot across all pairs. These rules also apply:

* The proxy can re-sign requests on the hosts listed in the access key ID entry's `injectHosts`
* For AWS STS and IAM, the proxy re-signs only `GetCallerIdentity` calls unless that `injectHosts` list has the host's exact name, such as `sts.us-east-1.amazonaws.com`. Other calls can return credentials the sandbox can't mask. Setting the list replaces the default, so keep the key's other hosts in it
* When `sessionTokenVar` is set, the proxy sends the real token as `x-amz-security-token` on re-signed requests
* Naming any of the conventional variables in a pair replaces the automatic pairing

### `sandbox.credentials.sigv4`

Choose what the sandbox proxy does with three AWS request forms it can't [re-sign](#sandbox-credentials-awspairs): `streaming` for aws-chunked streaming uploads, `presigned` for presigned URLs, and `sigv4a` for SigV4A asymmetric signatures. This applies only to requests signed with a masked pair's placeholder access key ID.

* **Scope**: [`User or managed`](#scopes)
* **Type**: object with `streaming`, `presigned`, and `sigv4a`, each one of:
  * `"deny"`: the proxy fails the request
  * `"passthrough"`: the proxy forwards the request signed with the masked placeholder, so the tool receives AWS's own rejection
* **Default**: unset, so every form is `"deny"`

This forwards streaming uploads instead of failing them at the proxy:

```json settings.json theme={null}
{
  "sandbox": {
    "credentials": {
      "sigv4": {
        "streaming": "passthrough"
      }
    }
  }
}
```

### `sandbox.network`

Control which hosts, ports, and sockets sandboxed commands can reach. The sandbox routes outbound traffic through a proxy that applies these lists; see [how new hosts get approved](/docs/en/sandbox-reference#hosts-outside-your-allowed-domains).

* **Scope**: [`Any file`](#scopes). `strictAllowlist`, `allowManagedDomainsOnly`, and `tlsTerminate` are read from fewer sources, as their entries say.
* **Type**: object with the sub-keys below
* **Default**: unset, so no domains are pre-allowed and your permission mode decides [what happens to each new host](/docs/en/sandbox-reference#hosts-outside-your-allowed-domains)

This pre-allows GitHub and npm, blocks `uploads.github.com`, and lets commands bind to localhost:

```json settings.json theme={null}
{
  "sandbox": {
    "network": {
      "allowedDomains": ["github.com", "*.npmjs.org"],
      "deniedDomains": ["uploads.github.com"],
      "allowLocalBinding": true
    }
  }
}
```

Claude Code merges the array sub-keys across settings scopes, so a project can add domains to your user list unless Claude Code [ignores repository entries](/docs/en/sandbox-admin-config#repository-settings-under-an-admin-required-sandbox). When `WebFetch(domain:...)` allow and deny rules [apply to the sandbox](/docs/en/sandbox-reference#permission-rules), Claude Code adds their domains to `allowedDomains` and `deniedDomains`.

### `sandbox.network.allowUnixSockets`

List the Unix socket paths sandboxed commands can connect to on macOS. Claude Code ignores this list on Linux and WSL2, where the seccomp filter can't inspect socket paths; use [`allowAllUnixSockets`](#sandbox-network-allowallunixsockets) there instead.

* **Scope**: [`Any file`](#scopes), with [limits on project and local settings](/docs/en/sandbox-admin-config#repository-settings-under-an-admin-required-sandbox)
* **Type**: array of strings, each a socket path
* **Default**: unset, so the macOS sandbox blocks every Unix socket

```json settings.json theme={null}
{
  "sandbox": {
    "network": {
      "allowUnixSockets": ["~/.ssh-agent.sock"]
    }
  }
}
```

A socket path can grant broad access: allowing `/var/run/docker.sock`, for example, lets a sandboxed command control the Docker daemon.

### `sandbox.network.allowAllUnixSockets`

Let sandboxed commands connect to every Unix socket, including the Docker socket, which can give control of the host. On Linux and WSL2, the sandbox's seccomp filter blocks `socket(AF_UNIX, ...)` calls, so use this key to permit Unix sockets there.

* **Scope**: [`Any file`](#scopes), with [limits on project and local settings](/docs/en/sandbox-admin-config#repository-settings-under-an-admin-required-sandbox)
* **Type**: Boolean
  * `true`: sandboxed commands can connect to every Unix socket. On Linux and WSL2 they can also connect to VM sockets, the `AF_VSOCK` address family
  * `false`: the sandbox blocks Unix-socket connections: on macOS except the paths in `allowUnixSockets`, and on Linux and WSL2 through the seccomp filter
* **Default**: `false`

```json settings.json theme={null}
{
  "sandbox": {
    "network": {
      "allowAllUnixSockets": true
    }
  }
}
```

On WSL2, `true` also reopens the interop socket that launches Windows binaries such as `cmd.exe` and `powershell.exe`.

### `sandbox.network.allowLocalBinding`

Let sandboxed commands on macOS listen on network ports, for example to start a dev server, and connect to any port on localhost. A command that listens on a non-loopback address accepts connections from other machines. A localhost service with no authentication, such as a debugger, can act for the command outside the sandbox.

The key has no effect on Linux and WSL2, where each sandboxed command has its own loopback interface. To reach a server on the host from Linux or WSL2, see [A sandboxed command can't reach a server on localhost](/docs/en/sandbox-troubleshooting#a-command-fails-to-reach-a-server-on-localhost).

* **Scope**: [`Any file`](#scopes), with [limits on project and local settings](/docs/en/sandbox-admin-config#repository-settings-under-an-admin-required-sandbox)
* **Type**: Boolean
  * `true`: sandboxed commands on macOS can listen on any local address and connect to any port on localhost
  * `false`: sandboxed commands on macOS can't listen on a port or connect directly to servers on localhost
* **Default**: `false`

```json settings.json theme={null}
{
  "sandbox": {
    "network": {
      "allowLocalBinding": true
    }
  }
}
```

### `sandbox.network.allowMachLookup`

List additional XPC and Mach service names the macOS sandbox may look up. Tools that communicate over XPC, such as the iOS Simulator or Playwright, need their services listed here. Sandboxed commands can reach outside the sandbox to each service that you list, and the sandbox doesn't confine what those services do for those commands.

* **Scope**: [`Any file`](#scopes), with [limits on project and local settings](/docs/en/sandbox-admin-config#repository-settings-under-an-admin-required-sandbox)
* **Type**: array of strings, each a service name; a single trailing `*` matches a prefix, and `"*"` alone matches every service
* **Default**: unset

This allows every service under the `com.apple.CoreSimulator.` prefix:

```json settings.json theme={null}
{
  "sandbox": {
    "network": {
      "allowMachLookup": ["com.apple.CoreSimulator.*"]
    }
  }
}
```

### `sandbox.network.allowedDomains`

Pre-allow domains for outbound traffic from sandboxed commands, so the sandbox doesn't prompt for them. Wildcards such as `*.example.com` match subdomains, and an optional `:port` suffix limits an entry to one port. An entry without a port matches every port, so a portless `localhost` or IP entry matches every service there.

A domain entry without a wildcard matches only the exact host it names, so `bitbucket.org` doesn't match `ssh.bitbucket.org`, Bitbucket Cloud's SSH host. To match a domain and its subdomains, list both `example.com` and `*.example.com`. A `*` inside or at the end of a name, as in `example.*`, matches nothing.

* **Scope**: [`Any file`](#scopes), with [limits on project and local settings](/docs/en/sandbox-admin-config#repository-settings-under-an-admin-required-sandbox). Only managed settings when [`allowManagedDomainsOnly`](#sandbox-network-allowmanageddomainsonly) is set.
* **Type**: array of strings, each a domain, wildcard pattern, or IP literal, with an optional `:port` suffix
* **Default**: unset, so your permission mode decides [what happens to each new host](/docs/en/sandbox-reference#hosts-outside-your-allowed-domains)

This pre-allows GitHub on every port, every npm subdomain, and one API host on port 443 only:

```json settings.json theme={null}
{
  "sandbox": {
    "network": {
      "allowedDomains": ["github.com", "*.npmjs.org", "api.example.com:443"]
    }
  }
}
```

Write IPv6 literals bracketed, with an optional port: `"[::1]"` allows every port and `"[::1]:443"` one port. If `claude doctor` reports `Sandbox network domain entries have unreliable spellings`, apply the fix it prints.

### `sandbox.network.deniedDomains`

Block domains for outbound traffic from sandboxed commands. Write entries in the wildcard, port, and IPv6 syntax of [`allowedDomains`](#sandbox-network-alloweddomains). A denied domain stays blocked even when an `allowedDomains` entry matches it too.

To block a domain and its subdomains, list the exact host and a wildcard entry, such as `bitbucket.org` and `*.bitbucket.org`. An entry for `bitbucket.org` doesn't block `ssh.bitbucket.org`, Bitbucket Cloud's SSH host.

* **Scope**: [`Any file`](#scopes)
* **Type**: array of strings, each a domain, wildcard pattern, or IP literal, with an optional `:port` suffix
* **Default**: unset

```json settings.json theme={null}
{
  "sandbox": {
    "network": {
      "deniedDomains": ["sensitive.cloud.example.com"]
    }
  }
}
```

Claude Code merges this list from every settings source the session loads even when `allowManagedDomainsOnly` is set.

An entry written with the trailing dot that marks a fully qualified domain name, such as `example.com.`, blocks the same connections as `example.com`.

### `sandbox.network.strictAllowlist`

Deny sandboxed commands access to hosts outside the allowlist instead of prompting for approval.

The allowlist is [`allowedDomains`](#sandbox-network-alloweddomains) plus domains from allow rules that [apply to the sandbox](/docs/en/sandbox-reference#permission-rules). When [`allowManagedDomainsOnly`](#sandbox-network-allowmanageddomainsonly) is set, the allowlist is only the managed settings entries. With `strictAllowlist` on, Claude Code ignores a repository's allowlist entries and auto mode's [per-command allowed domains](/docs/en/sandbox-reference#per-command-allowed-domains-in-auto-mode).

* **Scope**: [`User or managed`](#scopes), and `--settings`. A repository can't turn it on or off.
* **Type**: Boolean
  * `true`: Claude Code denies sandboxed commands access to hosts outside the allowlist
  * `false`: Claude Code allows, asks you about, or refuses a host outside the allowlist [by permission mode](/docs/en/sandbox-reference#hosts-outside-your-allowed-domains), unless a setting such as [`allowManagedDomainsOnly`](#sandbox-network-allowmanageddomainsonly) refuses it first
* **Default**: `false`

```json settings.json theme={null}
{
  "sandbox": {
    "network": {
      "strictAllowlist": true
    }
  }
}
```

In-process tools such as `WebFetch` still follow their [permission rules](/docs/en/sandbox-reference#permission-rules). When any of the honored sources sets the `strictAllowlist` key to `true`, it stays on.

### `sandbox.network.allowManagedDomainsOnly`

Lock the network allowlist to what managed settings define. The sandbox then honors only managed allow entries, such as `allowedDomains` and `WebFetch(domain:...)` allow rules, and blocks a non-allowed domain automatically.

By default, the `WebFetch` tool doesn't read this key, so its own [permission rules](/docs/en/permissions#webfetch) still apply.

* **Scope**: [`Managed`](#scopes)
* **Type**: Boolean
  * `true`: the sandbox honors only managed allow entries and blocks a non-allowed domain automatically
  * `false`: domains from other settings files can merge into the allowlist
* **Default**: `false`

This locks the allowlist to GitHub and npm and ignores any domains developers add:

```json managed-settings.json theme={null}
{
  "sandbox": {
    "network": {
      "allowManagedDomainsOnly": true,
      "allowedDomains": ["github.com", "*.npmjs.org"]
    }
  }
}
```

While the key is `true`, Claude Code ignores [some repository settings](/docs/en/sandbox-admin-config#repository-settings-under-an-admin-required-sandbox) and auto mode's [per-command allowed domains](/docs/en/sandbox-reference#per-command-allowed-domains-in-auto-mode), and only managed settings can set a [proxy port](#sandbox-network-httpproxyport).

Denied domains still merge from every source the session loads. See [Limit which sandbox settings developers can change](/docs/en/sandbox-admin-config#keep-developers-from-widening-the-policy).

### `sandbox.network.httpProxyPort`

Point the sandbox at your own HTTP proxy instead of the one Claude Code runs. Organizations do this to inspect HTTPS traffic, apply their own filtering rules, or log requests. Your proxy takes over filtering, and Claude Code stops applying its domain lists and network prompts to traffic sent there. When unset, Claude Code starts its own proxy for HTTP traffic.

* **Scope**: [`Any file`](#scopes). Only managed settings when [`allowManagedDomainsOnly`](#sandbox-network-allowmanageddomainsonly) is set. Otherwise, set the port in user or managed settings, because each of these makes Claude Code ignore it in project and local settings:
  * The [`allowUnsandboxedCommands`](/docs/en/sandbox-admin-config#repository-settings-under-an-admin-required-sandbox) key is `false` in managed settings, or in `--settings` unless managed settings set it to `true`
  * The [`strictAllowlist`](#sandbox-network-strictallowlist) key is on
  * Managed settings or `--settings` deny a domain
* **Type**: number, a local TCP port
* **Default**: unset, so Claude Code runs its own proxy

```json settings.json theme={null}
{
  "sandbox": {
    "network": {
      "httpProxyPort": 8080
    }
  }
}
```

Set [`socksProxyPort`](#sandbox-network-socksproxyport) too if your proxy should carry SOCKS traffic. Otherwise commands can use the built-in proxy for SOCKS traffic. If your network requires a corporate proxy, configure your proxy to forward to it.

For a proxy on another machine, set [`HTTPS_PROXY`](/docs/en/network-config#proxy-configuration) instead.

### `sandbox.network.socksProxyPort`

Point the sandbox at your own SOCKS5 proxy instead of the one Claude Code runs. Your proxy takes over filtering, and Claude Code stops applying its domain lists and network prompts to traffic sent there. When unset, Claude Code starts its own proxy for SOCKS traffic.

* **Scope**: [`Any file`](#scopes), with the same limits as [`httpProxyPort`](#sandbox-network-httpproxyport)
* **Type**: number, a local TCP port
* **Default**: unset, so Claude Code runs its own proxy

```json settings.json theme={null}
{
  "sandbox": {
    "network": {
      "socksProxyPort": 8081
    }
  }
}
```

### `sandbox.network.tlsTerminate`

Make the sandbox proxy terminate TLS so it can read the contents of HTTPS requests. This is experimental, and `mask` [credential substitution](#sandbox-credentials) requires it. TLS termination doesn't add content filtering. Set `{}` to generate an ephemeral certificate authority for the session, or set `caCertPath` and `caKeyPath` to use your own.

* **Scope**: [`User or managed`](#scopes). A repository can't switch it on or supply a certificate authority.
* **Type**: object with optional `caCertPath` and `caKeyPath` strings, each a file path
* **Default**: unset, so the proxy doesn't terminate or inspect TLS

```json settings.json theme={null}
{
  "sandbox": {
    "network": {
      "tlsTerminate": {}
    }
  }
}
```

When more than one honored source sets it, Claude Code uses the value from the highest-precedence source: managed settings, then the `--settings` flag, then user settings.

## Memory and context

Control what Claude Code loads into context, how it compacts, and where it keeps memory and plans. See [Manage context](/docs/en/context-window) and [Memory](/docs/en/memory).

### `autoCompactEnabled`

Have Claude Code [compact the conversation automatically](/docs/en/context-window#when-your-context-fills-up) when context approaches the [auto-compact window](#autocompactwindow). Appears in `/config` as **Auto-compact**, and toggling it there writes this key to your user settings.

* **Scope**: [`Any file`](#scopes)
* **Type**: Boolean
  * `true`: Claude Code compacts the conversation automatically when context approaches the auto-compact window
  * `false`: Claude Code doesn't compact automatically
* **Default**: `true`
* **Per-session overrides**: [`DISABLE_AUTO_COMPACT`](/docs/en/env-vars) turns auto-compact off for one session; whichever of the two turns it off, the other can't turn it back on

```json settings.json theme={null}
{
  "autoCompactEnabled": false
}
```

The manual `/compact` command keeps working while auto-compact is off. If you turn auto-compact off, [idle compaction](#idlecompaction) turns off too.

### `autoCompactWindow`

Set how full the context window gets before Claude Code [compacts automatically](/docs/en/context-window#when-your-context-fills-up).

* **Scope**: [`Any file`](#scopes)
* **Type**: number of tokens, at least `100000`. Claude Code caps the value at your model's context window; the [models overview](https://platform.claude.com/docs/en/about-claude/models/overview) lists each model's window
* **Default**: unset, so Claude Code picks a [window tuned for your model](/docs/en/model-config#default-auto-compact-thresholds)
* **Per-session overrides**: a size you pass to [`--autocompact`](/docs/en/cli-reference#cli-flags) takes precedence over this key for one session, and [`CLAUDE_CODE_AUTO_COMPACT_WINDOW`](/docs/en/env-vars) takes precedence over both unless Claude Code [ignores the variable's value](/docs/en/model-config#claude_code_auto_compact_window-values)

```json settings.json theme={null}
{
  "autoCompactWindow": 500000
}
```

The [`/autocompact`](/docs/en/commands#all-commands) command saves a window for the current model under [`modelSettings`](#modelsettings), which takes precedence over this key in the same file for that model. [Set the auto-compact window](/docs/en/model-config#set-the-auto-compact-window) covers how the command, flag, variable, and setting interact.

To change the current model's window from a terminal session, you can also run `/config` and pick a size in the **Auto-compact window** row. Claude Code saves your choice for that model under [`modelSettings`](#modelsettings). The row requires Claude Code v2.1.334 or later.

### `autoMemoryDirectory`

Store [auto memory](/docs/en/memory#storage-location) in a directory of your choice instead of the per-project default.

* **Scope**: [`Any file`](#scopes)
* **Type**: string, an absolute or `~/`-prefixed directory path
* **Default**: unset, so Claude Code uses `~/.claude/projects/<project>/memory/`

```json settings.json theme={null}
{
  "autoMemoryDirectory": "~/my-memory-dir"
}
```

From project or local settings, Claude Code honors this key under the same [workspace trust rule as hooks](/docs/en/permissions#what-runs-before-you-trust-a-folder), since a cloned repository can supply those files.

### `autoMemoryEnabled`

Turn [auto memory](/docs/en/memory#enable-or-disable-auto-memory) on or off. When `false`, Claude doesn't read from or write to the auto memory directory. You can also toggle it with `/memory` during a session, which writes this key to your user settings.

* **Scope**: [`Any file`](#scopes)
* **Type**: Boolean
  * `true`: the same as unset; auto memory stays on unless something that outranks this key turns it off for the session, such as `--bare`, safe mode, or `CLAUDE_CODE_DISABLE_AUTO_MEMORY`
  * `false`: Claude doesn't read from or write to the auto memory directory
* **Default**: `true`
* **Per-session overrides**: [`CLAUDE_CODE_DISABLE_AUTO_MEMORY`](/docs/en/env-vars) takes precedence over this key for one session, in either direction

```json settings.json theme={null}
{
  "autoMemoryEnabled": false
}
```

### `bashOutputMaxChars`

Set how many characters of a successful Bash or PowerShell command's [output Claude receives inline](/docs/en/tools-reference#output-limits). When output passes the limit, Claude Code saves it to a file and Claude receives a short preview plus the file's path. Raise the limit when command output, such as a verbose build or a full test-suite log, routinely overflows the default and you want Claude to read it without opening the file. Requires Claude Code v2.1.261 or later.

* **Scope**: [`Any file`](#scopes)
* **Type**: number of characters, a positive integer. Claude Code clamps the value into the range `4000` to `128000`
* **Default**: unset, so Claude receives up to 30,000 characters inline

```json settings.json theme={null}
{
  "bashOutputMaxChars": 100000
}
```

When you set this key, Claude Code ignores the [`BASH_MAX_OUTPUT_LENGTH`](/docs/en/env-vars) environment variable.

### `claudeMd`

Inject CLAUDE.md-style instructions as organization-managed memory without deploying a separate file. Claude Code loads the text as a managed memory entry ahead of user and project CLAUDE.md files.

* **Scope**: [`Managed`](#scopes)
* **Type**: string, the text of a CLAUDE.md file; write it as you would the file, Markdown included, with line breaks as `\n`
* **Default**: unset

This example deploys two rules as a short Markdown list:

```json managed-settings.json theme={null}
{
  "claudeMd": "# Engineering rules\n\n- Always run make lint before committing.\n- Never push directly to main."
}
```

See [Deploy organization-wide CLAUDE.md](/docs/en/memory#deploy-organization-wide-claude-md).

### `claudeMdExcludes`

Skip specific `CLAUDE.md` files when Claude Code loads [memory](/docs/en/memory#exclude-specific-claude-md-files). In a large monorepo, use it to skip CLAUDE.md files from other teams that aren't relevant to your work; [Exclude irrelevant CLAUDE.md files](/docs/en/large-codebases#exclude-irrelevant-claude-md-files) in the large-codebases guide walks through that case. Patterns match against absolute file paths.

* **Scope**: [`Any file`](#scopes)
* **Type**: array of strings, each a glob pattern or absolute path
* **Default**: unset, so Claude Code loads every CLAUDE.md it finds

```json settings.json theme={null}
{
  "claudeMdExcludes": ["**/vendor/**/CLAUDE.md"]
}
```

Exclusions apply only to user, project, and local memory files; managed policy CLAUDE.md files can't be excluded.

### `env`

Set environment variables for every session and for the subprocesses Claude Code starts from it. Most variables in the [environment variables reference](/docs/en/env-vars) can go here, which is how you apply one to every session or roll it out to your team. Project and local settings can't set [some of them](#variables-claude-code-ignores-in-env).

* **Scope**: [`Any file`](#scopes)
* **Type**: object mapping variable names to string values
* **Default**: unset

This example turns off automatic compaction and routes API requests through a proxy:

```json settings.json theme={null}
{
  "env": {
    "DISABLE_AUTO_COMPACT": "1",
    "ANTHROPIC_BASE_URL": "https://proxy.example.com"
  }
}
```

#### How `env` values interact with your shell

* A value here overwrites the same variable exported in your shell, and when more than one settings file sets a variable, the [highest-precedence](/docs/en/settings#settings-precedence) one applies. [Variables Claude Code ignores in `env`](#variables-claude-code-ignores-in-env) lists the exceptions.
* In sessions that the Claude Desktop app or a [self-hosted environment](/docs/en/self-hosted-environments) runner starts, Claude Code ignores the `env` value for most variables already set when the session starts.

  In Desktop's local **Code** tab sessions, managed settings from an [admin source](/docs/en/managed-settings#how-claude-code-combines-managed-sources) can still override some of those variables, such as `CLAUDE_CODE_AUTO_COMPACT_WINDOW`. With Claude Code v2.1.314 or later, they can also override some TLS trust variables, such as `NODE_EXTRA_CA_CERTS`.
* To cancel a provider variable that your shell exports, such as `CLAUDE_CODE_USE_VERTEX`, [set it to an empty string](/docs/en/env-vars#precedence) in `env`.
* `NO_COLOR` and `FORCE_COLOR` set here reach only subprocesses. To change Claude Code's own interface colors, set them in your shell before launching `claude`.
* Values here are plain text in the settings file and reach every subprocess Claude Code starts. For an OTLP bearer token that rotates, use [`otelHeadersHelper`](#otelheadershelper); for API credentials, use [`apiKeyHelper`](#apikeyhelper).

#### When Claude Code applies `env` values

* From user settings and managed settings: at startup, and again in a running local session when a saved change alters the merged `env`.
* From `--settings`: at startup.
* From project and local settings: after you trust the workspace, or at startup in `-p` mode, which skips the trust dialog. A running [local session](/docs/en/glossary#cloud-session) reapplies the values when a saved change alters the merged `env`.
* Variables Claude Code classifies as safe, such as model selection, timeouts and limits, and feature toggles: at startup from every settings file, apart from the [variables project and local settings can't set](#variables-claude-code-ignores-in-env).
* After you [move the session with `/cd`](/docs/en/permissions#move-the-session-to-another-directory) on v2.1.246 or later: the new directory's project and local `env` values, on top of the previous directory's.

#### Variables Claude Code ignores in `env`

* Project and local settings can't set variables that a checked-out repository shouldn't control; set those in your shell, user settings, or managed settings instead. Claude Code drops each one, apart from a few values that turn telemetry off, and logs a warning you can see with `claude --debug`. They include:

  * Variables that choose where Claude Code stores or writes its own files: `CLAUDE_CONFIG_DIR`, `CLAUDE_CODE_TMPDIR`, and the operating-system directory variables such as `HOME`, `TMPDIR`, `TMP`, `TEMP`, and the `XDG_*` family.
  * Windows variables that pick the programs and machine-wide configuration for the processes Claude Code starts, such as `SystemRoot`, `ComSpec`, `ProgramData`, `LOCALAPPDATA`, `PATHEXT`, `PSModulePath`, and the `ProgramFiles` family.
  * Variables that export session content: [`OTEL_LOG_RAW_API_BODIES`](/docs/en/env-vars#variables) and the detailed beta tracing pair `ENABLE_BETA_TRACING_DETAILED` and `BETA_TRACING_ENDPOINT`.
  * The [OpenTelemetry exporter](/docs/en/monitoring-usage) variables that turn telemetry on, choose where it goes, or choose what content it captures:

    * `CLAUDE_CODE_ENABLE_TELEMETRY`, plus the enhanced telemetry beta pair `CLAUDE_CODE_ENHANCED_TELEMETRY_BETA` and `ENABLE_ENHANCED_TELEMETRY_BETA`
    * The exporter selectors `OTEL_LOGS_EXPORTER`, `OTEL_METRICS_EXPORTER`, and `OTEL_TRACES_EXPORTER`
    * The content variables `OTEL_LOG_USER_PROMPTS`, `OTEL_LOG_ASSISTANT_RESPONSES`, `OTEL_LOG_TOOL_CONTENT`, and `OTEL_LOG_TOOL_DETAILS`
    * `OTEL_EXPORTER_OTLP_*` variables whose names end in `_ENDPOINT`, `_HEADERS`, `_PROTOCOL`, `_CERTIFICATE`, `_CLIENT_KEY`, or `_INSECURE`, in the generic and per-signal forms, such as `OTEL_EXPORTER_OTLP_ENDPOINT` and `OTEL_EXPORTER_OTLP_METRICS_HEADERS`
    * `OTEL_EXPORTER_PROMETHEUS_HOST` and `OTEL_EXPORTER_PROMETHEUS_PORT`
    * `OTEL_RESOURCE_INCLUDE_HOST`, which [adds the machine's name and ID](/docs/en/monitoring-usage#identify-the-machine-a-session-ran-on)

    Only these values still apply from project and local settings, because they turn something off: `none` for the three exporter selectors, and an off value such as `0` for `OTEL_LOG_USER_PROMPTS`, `OTEL_LOG_TOOL_CONTENT`, and `OTEL_LOG_TOOL_DETAILS`. Such a value overrides the same variable in your user settings, but not one that the environment you start Claude Code from, a `--settings` file, or managed settings sets.

    When a project or local settings file sets a variable in this group, a local interactive session shows a notice at startup. Run `/status` or `claude doctor` to see which ones Claude Code ignored and which turned telemetry off; both list names, never values. A non-interactive run with `-p` or an Agent SDK session shows no notice, so check that your collector still receives data after you upgrade. If it doesn't, set the variables in your user settings, managed settings, the job's environment, or a file you pass with `--settings`.

    Ignoring this group in project and local settings requires Claude Code v2.1.282 or later.
  * Variables that change how Claude Code starts or syncs, such as `CLAUDE_CODE_PROCESS_WRAPPER`, `CLAUDE_CODE_SYNC_SKILLS`, `CLAUDE_CODE_SYNC_PLUGINS`, `CLAUDE_CODE_PLUGIN_CACHE_DIR`, and `CLAUDE_CODE_PLUGIN_SEED_DIR`.
  * Variables that set your claude.ai sign-in, such as [`CLAUDE_CODE_OAUTH_TOKEN`, `CLAUDE_CODE_OAUTH_REFRESH_TOKEN`, and `CLAUDE_CODE_OAUTH_SCOPES`](/docs/en/env-vars#variables).
  * The [screen reader mode](/docs/en/accessibility) variable `CLAUDE_AX_SCREEN_READER` and the other variables whose names start with `CLAUDE_AX_`, such as [`CLAUDE_AX_STARTUP_QUIET_MS`](/docs/en/env-vars#variables).
  * [`CLAUDE_CODE_USER_DIALOG_TIMEOUT_MS`](/docs/en/env-vars#variables), which sets the timer on an unanswered dialog.
  * [`CLAUDE_CODE_DISABLE_ATTACHMENTS`](/docs/en/env-vars#variables), which turns off attachment processing.
  * [`CLAUDE_CODE_DISABLE_FILE_MENTIONS`](/docs/en/env-vars#variables), which stops Claude Code from expanding `@` mentions of files and directories.

  Before v2.1.251, project and local settings could also set the variables in this list that choose where Claude Code writes its files or that export session content, except `HOME` and `XDG_CONFIG_HOME`. Before v2.1.290, they could also set the dialog timer variables and `CLAUDE_CODE_DISABLE_ATTACHMENTS`.
* You can turn on [Code Mode](/docs/en/code-mode) with [`CLAUDE_CODE_EXPERIMENTAL_CODE_MODE`](/docs/en/env-vars#variables) from your shell, user settings, or a `--settings` file, and not from managed, project, or local settings. With a `0` in any of the first three or in managed settings, Code Mode stays off whatever you set elsewhere. When managed settings contain a `1`, set your own `1` in user settings, because a `1` in your shell is ignored
* Identity variables that Claude Code's hosting environments own, such as `CLAUDE_CODE_REMOTE` and `CLAUDE_CODE_ACCOUNT_UUID`, are ignored from every file.
* [`CLAUDE_CODE_MESSAGING_SOCKET` and `CLAUDE_CODE_MESSAGING_TOKEN`](/docs/en/env-vars#variables), which Claude Code exports itself, are ignored from every file. Ignoring the socket variable requires Claude Code v2.1.224 or later, and ignoring the token requires v2.1.228 or later.
* [`CLAUDE_CODE_PROJECT_DIR_NAME`](/docs/en/sessions#name-the-project-directory-yourself), which Claude Code reads from the launch environment only, is ignored from every file; requires v2.1.234 or later.
* [`CLAUDE_CODE_RESTRICTED`](/docs/en/env-vars#variables), which Claude Code reads from the launch environment only, is ignored from every file.
* [`CLAUDE_CODE_ATTRIBUTION_PROJECT`](/docs/en/env-vars#variables), which Claude Code reads from the launch environment only, is ignored from every file; requires Claude Code v2.1.305 or later. To name a Project in a settings file, use [`attributionProject`](#attributionproject).
* [`CLAUDE_CODE_DISABLE_POWERSHELL_CMD_RM_DENY`](/docs/en/env-vars#variables), which Claude Code reads from the launch environment only, is ignored from every file. The variable requires Claude Code v2.1.283 or later.
* [`CLAUDE_CODE_DISABLE_DANGEROUS_RM_TIMEOUT`, `CLAUDE_CODE_DISABLE_SUBSTITUTION_RM_PROMPT`, `CLAUDE_CODE_DISABLE_INLINE_SHELL_RM_PROMPT`, `CLAUDE_CODE_STRICT_INLINE_SHELL_RM_PROMPT`, `CLAUDE_CODE_DISABLE_MOUNTED_DRIVE_RM_PROMPT`, `CLAUDE_CODE_DISABLE_ULTRAREVIEW_TRUST_CHECK`, and `CLAUDE_CODE_DISABLE_UNCHECKED_ACTIONS_ERROR`](/docs/en/env-vars#variables), which Claude Code reads from the launch environment only, are ignored from every file.
* [`CLAUDE_CODE_EVEN_MORE_DANGEROUSLY_SKIP_PERMISSIONS`](/docs/en/env-vars#variables), which Claude Code reads from the launch environment only, is ignored from every file.
* [`CLAUDE_CODE_WARN_DISK_FREE_GIB` and `CLAUDE_CODE_WARN_MEMORY_FREE_GIB`](/docs/en/env-vars#variables), which Claude Code reads from the launch environment only, are ignored from every file. The variables require Claude Code v2.1.304 or later.

### `fileCheckpointingEnabled`

Have Claude Code snapshot the files Claude edits so [`/rewind`](/docs/en/checkpointing) can restore them. Appears in `/config` as **Rewind code (checkpoints)**, and toggling it there writes this key to your user settings.

* **Scope**: [`Any file`](#scopes)
* **Type**: Boolean
  * `true`: Claude Code snapshots the files Claude edits so `/rewind` can restore them
  * `false`: in an interactive terminal session, Claude Code doesn't snapshot files, so `/rewind` can't restore them
* **Default**: `true`
* **Per-session overrides**: [`CLAUDE_CODE_DISABLE_FILE_CHECKPOINTING`](/docs/en/env-vars) turns checkpointing off for one session; whichever of the two turns it off, the other can't turn it back on

```json settings.json theme={null}
{
  "fileCheckpointingEnabled": false
}
```

In a `-p` run or an Agent SDK session, Claude Code ignores this key unless your organization's [managed settings](/docs/en/managed-settings) set it to `false`, and then checkpointing stays off. That exception requires Claude Code v2.1.331 or later. Without that `false`, turn checkpointing on with the SDK's `enableFileCheckpointing` option, or with `CLAUDE_CODE_ENABLE_SDK_FILE_CHECKPOINTING=true` in a bare `-p` run. See [File checkpointing in the Agent SDK](/docs/en/agent-sdk/file-checkpointing).

To stop snapshots in the VS Code extension's chat panel or the desktop app's Code tab, use `CLAUDE_CODE_DISABLE_FILE_CHECKPOINTING` instead of this key. The variable also stops them in the terminal.

Add the variable to the [`env`](#env) block of your user settings on the machine where the session runs:

```json ~/.claude/settings.json theme={null}
{
  "env": {
    "CLAUDE_CODE_DISABLE_FILE_CHECKPOINTING": "1"
  }
}
```

### `idleCompaction`

Idle compaction [compacts](/docs/en/context-window#what-survives-compaction) a long conversation that you've stepped away from. Your next message then sends a summary instead of the whole conversation. Once compacted, the conversation shows a notice:

* **Terminal**: a line that starts with `Compacted while idle, before the prompt cache expired`
* **[VS Code chat panel](#idle-compaction-in-vs-code-and-the-desktop-app)**: a notice that includes `a summary written while you were away`
* **[Desktop app](#idle-compaction-in-vs-code-and-the-desktop-app)**: the same notice, inside a row whose label includes `Claude Code notice`. If you don't see that row or its text, switch to the [Verbose view mode](/docs/en/desktop#switch-view-modes).

Idle compaction is on by default for conversations that meet all of these conditions:

* **Session**: you're in an interactive terminal session, in the VS Code extension's chat panel, or in the desktop app's Code tab when the session runs on your machine or over SSH
* **Auto-compaction**: [`autoCompactEnabled`](#autocompactenabled) is on. In the VS Code chat panel and the desktop app, [`precomputeCompactionEnabled`](#precomputecompactionenabled) isn't set to `false`.
* **Prompt cache**: the conversation is on the [one-hour prompt cache TTL](/docs/en/prompt-caching#which-ttl-each-request-gets)
* **Size**: the conversation's context has reached the token threshold, which you can [change](#change-the-idle-compaction-threshold) from its default of 200,000
* **Idle time**: about an hour has passed since the last request, and your computer stays awake until then

If you see `Resumed from a summary to save usage`, Claude Code compacted the session you [resumed](/docs/en/sessions#resume-a-session).

To turn off idle compaction and the automatic summary on resume, set this key to `false`.

* **Scope**: [`Any file`](#scopes)
* **Type**: Boolean
  * `true`: Claude Code compacts idle conversations that meet the conditions
  * `false`: Claude Code doesn't compact while your session is idle or automatically on resume
* **Default**: `true`
* **Per-session overrides**: [`DISABLE_AUTO_COMPACT`](/docs/en/env-vars) turns idle compaction off along with auto-compaction

```json settings.json theme={null}
{
  "idleCompaction": false
}
```

To turn idle compaction off or on from inside a terminal session, run `/config` and change the **Idle compaction** row. Your choice is saved to your user settings and applies right away. The row requires Claude Code v2.1.302 or later. If you run one of those versions and `/config` doesn't show the row, check for these causes:

* **Another settings source sets the key**: a value in managed settings, the `--settings` flag, or a project or local settings file overrides your user settings. Change the key in that source instead
* **Feature flags are unavailable on a version before v2.1.314**: where Claude Code can't [fetch feature flags from Anthropic](/docs/en/env-vars#features-that-need-feature-flag-fetching), idle compaction doesn't run, so there is nothing to turn off

The key requires Claude Code v2.1.290 or later. On an earlier version, which ignores this key, turn off [`autoCompactEnabled`](#autocompactenabled) to stop idle compaction.

#### Change the idle compaction threshold

Set [`CLAUDE_CODE_IDLE_COMPACT_MIN_TOKENS`](/docs/en/env-vars) to the number of tokens a conversation's context must reach before idle compaction applies to it. Use a positive whole number. Values below `100000` are raised to `100000`, the lowest threshold.

At the default, a conversation on a 200K context window auto-compacts before it reaches 200,000 tokens. This example lowers the threshold to 150,000 so that those conversations qualify:

```json settings.json theme={null}
{
  "env": {
    "CLAUDE_CODE_IDLE_COMPACT_MIN_TOKENS": "150000"
  }
}
```

#### Idle compaction in VS Code and the desktop app

A notice like this one means Claude Code [replaced your earlier conversation with a summary](/docs/en/context-window#what-survives-compaction) that Claude now works from:

```text theme={null}
Compacted using a summary written while you were away · turn off with "idleCompaction": false in settings.json
```

You don't need to do anything. To turn idle compaction off, set `idleCompaction` to `false` in `~/.claude/settings.json` on the machine or WSL distribution where the session runs, or in another [settings file](/docs/en/settings#settings-files-and-who-they-affect).

### `plansDirectory`

Choose where Claude Code stores the plan files it writes in [plan mode](/docs/en/permission-modes#analyze-before-you-edit-with-plan-mode). Claude Code resolves the path relative to the project root.

* **Scope**: [`Any file`](#scopes)
* **Type**: string, a path relative to the project root
* **Default**: unset, so Claude Code uses `~/.claude/plans`

```json settings.json theme={null}
{
  "plansDirectory": "./plans"
}
```

Claude Code stores plans in `~/.claude/plans` instead of the directory you set in cases such as these:

* **Outside the project root**: the path resolves outside the project root, as `"../plans"` does.
* **Backslash on macOS, Linux, and WSL**: the resolved path contains a backslash, as the Windows-style `"docs\\plans"` does. Write `"docs/plans"`, which works on Windows too.

### `precomputeCompactionEnabled`

With precompute compaction, Claude Code can summarize your conversation in the background before your context fills up, so that you wait less when [automatic compaction](/docs/en/context-window#when-your-context-fills-up) runs. Precompute compaction can run on Pro, Max, Ultra, and Team plans, in interactive terminal sessions, in [background sessions](/docs/en/agent-view), and in the desktop app's [local, SSH, and WSL sessions](/docs/en/desktop#environment-configuration). It requires [feature-flag fetching](/docs/en/env-vars#features-that-need-feature-flag-fetching).

Each background summary counts toward your usage. To turn precompute compaction off, set `precomputeCompactionEnabled` to `false`. If you see the **Precompute compaction** row in `/config` in a terminal session, you can turn it off there.

* **Scope**: [`Any file`](#scopes)
* **Type**: Boolean
  * `true`: Claude Code can write the summary in the background where precompute compaction is available
  * `false`: Claude Code writes the summary when the conversation compacts. [Idle compaction](#idlecompaction) also turns off in the VS Code extension's chat panel and the desktop app.
* **Default**: unset, so precompute compaction is on for Pro, Max, Ultra, and Team plans in the sessions where it's available. From v2.1.219 until v2.1.283, the default was `false`.

```json settings.json theme={null}
{
  "precomputeCompactionEnabled": false
}
```

### `skillListingBudgetFraction`

Each turn, Claude sees a [listing of your skills](/docs/en/skills#skill-descriptions-are-cut-short) with their descriptions, and Claude Code caps that listing at a share of the context window. When the listing is over the cap, Claude Code keeps every skill's name but drops the descriptions of the least-used skills, so Claude can still invoke those skills but is less likely to choose one on its own. Raise this key to keep more descriptions visible at the cost of more context per turn.

* **Scope**: [`Any file`](#scopes)
* **Type**: number, a fraction greater than `0` and at most `1`
* **Default**: `0.01`, which reserves 1% of the context window

```json settings.json theme={null}
{
  "skillListingBudgetFraction": 0.02
}
```

To see how much context the listing uses and which skills contribute most, run `/doctor`.

### `skillListingMaxDescChars`

Each turn, Claude sees a [listing of your skills](/docs/en/skills#skill-descriptions-are-cut-short) that shows each skill's `description` and `when_to_use` text. This key caps how many characters of that text Claude Code shows per skill; longer text is cut at the cap.

* **Scope**: [`Any file`](#scopes)
* **Type**: number of characters, a positive integer
* **Default**: `1536`

```json settings.json theme={null}
{
  "skillListingMaxDescChars": 2048
}
```

Raise it to keep long descriptions intact at the cost of more context per turn; lower it to fit more skills under [`skillListingBudgetFraction`](#skilllistingbudgetfraction).

### `taskOutputMaxChars`

> [!WARNING]
>
> Removed in v2.1.277, together with the `TaskOutput` tool it sized. Setting it has no effect on current versions. Claude reads a background task's [output file](/docs/en/tools-reference#background-commands) with `Read` instead.

Through v2.1.276, you set this key to the number of characters of a [background task's](/docs/en/tools-reference#background-commands) output that Claude received inline when it read the task with the `TaskOutput` tool.

## Interface and terminal

Change how Claude Code looks and behaves in your terminal: theme, editor mode, status line, spinner, notifications inside the session, and accessibility. See [Terminal configuration](/docs/en/terminal-config).

### `askUserQuestionTimeout`

Let an unanswered [`AskUserQuestion`](/docs/en/tools-reference) dialog auto-continue after a period of idle time, submitting whatever options you had already selected. Set it when you step away and want Claude to continue without you. With the default, questions wait until you answer them. For when the timer pauses or never starts, see [Question auto-continue timeout](/docs/en/tools-reference#question-auto-continue-timeout).

* **Scope**: [`User or managed`](#scopes)
* **Type**: string, one of `"60s"`, `"5m"`, `"10m"`, or `"never"`
* **Default**: `"never"`

```json settings.json theme={null}
{
  "askUserQuestionTimeout": "5m"
}
```

Appears in `/config` as **Question auto-continue timeout**, which writes this key to user settings; Claude Code hides the row while managed settings or the `--settings` flag set the key.

### `autoContinueAtUsageLimit`

After a claude.ai usage limit stops your session, wait in the open session and continue the task automatically after the reset. See [Turn automatic continue off](/docs/en/interactive-mode#turn-automatic-continue-off). Requires Claude Code v2.1.234 or later.

* **Scope**: [`User or managed`](#scopes). Read from user settings, `--settings`, and managed settings only. When none of those sets the key, a project or local settings file that sets it turns the feature off rather than being ignored.
* **Type**: Boolean
  * `true`: after a claude.ai usage limit stops your session, Claude Code waits in the open session and continues the task automatically after the reset
  * `false`: Claude Code doesn't start the wait on its own. You can still [start a wait yourself](/docs/en/interactive-mode#start-a-wait-yourself) from the usage-limit options menu
* **Default**: `true`

```json settings.json theme={null}
{
  "autoContinueAtUsageLimit": false
}
```

Appears in `/config` as **Continue automatically at usage limit**, which writes this key to user settings; Claude Code hides the row while managed settings or the `--settings` flag set the key.

### `autoScrollEnabled`

Follow new output to the bottom of the conversation in [fullscreen rendering](/docs/en/fullscreen).

* **Scope**: [`Any file`](#scopes)
* **Type**: Boolean
  * `true`: the conversation follows new output to the bottom
  * `false`: you stay where you scrolled while Claude keeps working; permission prompts still appear below the transcript
* **Default**: `true`

```json settings.json theme={null}
{
  "autoScrollEnabled": false
}
```

Appears in `/config` as **Auto-scroll** when fullscreen rendering is on, which writes this key to user settings.

### `axScreenReader`

Render screen-reader friendly output: flat text without decorative borders or animations. Screen-reader mode uses the classic renderer, so the `tui` setting has no effect while it is active; attached [background sessions](/docs/en/agent-view) still render fullscreen.

* **Scope**: [`User or managed`](#scopes). You can also set the key in a file you pass with `--settings`. Claude Code ignores the key in project and local settings, so neither a repository nor your own `.claude/settings.local.json` can turn screen-reader mode on or off.
* **Type**: Boolean
  * `true`: Claude Code renders flat text without decorative borders or animations, using the classic renderer
  * `false`: Claude Code renders normally
* **Default**: unset, so screen-reader mode is off
* **Per-session overrides**: [`--ax-screen-reader`](/docs/en/cli-reference#cli-flags) takes precedence over [`CLAUDE_AX_SCREEN_READER`](/docs/en/env-vars), and both take precedence over this key for one session

```json settings.json theme={null}
{
  "axScreenReader": true
}
```

### `bashEditDiffEnabled`

Choose whether Claude Code records which files changed in a Git repository while a Bash command runs. When it records them, you see their diff in the terminal after the command, and your [PostToolUse Bash hooks](/docs/en/hooks#bash) receive the changed-file list.

A listed file isn't always one the command changed. A change that another program or another Bash call made while the command ran can appear there too.

Set the key to `true` to record them in every permission mode. Requires Claude Code v2.1.269 or later.

* **Scope**: [`User or managed`](#scopes). A `true` counts only from your user settings, JSON passed with `--settings`, or [managed settings](/docs/en/managed-settings), so a `true` in a repository's `.claude/settings.json` or `.claude/settings.local.json` can't turn the recording on. A `false` in either repository file still turns it off unless a [higher-precedence](/docs/en/settings#settings-precedence) file sets `true`.
* **Type**: Boolean
* **Default**: unset, so Claude Code records changes in auto mode and `bypassPermissions` mode when it directs Claude to edit files through Bash
* **Per-session overrides**: [`CLAUDE_CODE_BASH_EDIT_DIFF`](/docs/en/env-vars) takes precedence over this key for one session

```json settings.json theme={null}
{
  "bashEditDiffEnabled": true
}
```

### `companyAnnouncements`

Show your organization's announcements to users at startup. If you list more than one, users can see a different entry, picked at random, at each launch after their first.

* **Scope**: [`Any file`](#scopes)
* **Type**: array of strings
* **Default**: unset, so no announcement shows

```json settings.json theme={null}
{
  "companyAnnouncements": [
    "Welcome to Acme Corp! Review our code guidelines at docs.example.com"
  ]
}
```

### `defaultShell`

Choose whether Bash or PowerShell runs the shell commands you type with the [`!` prefix](/docs/en/interactive-mode#shell-mode-with-prefix) in the input box, the ones Claude Code runs directly and adds to the session.

`"powershell"` works only while the [PowerShell tool](/docs/en/tools-reference#powershell-tool) is on. To turn it on, set `CLAUDE_CODE_USE_POWERSHELL_TOOL=1`.

* **Scope**: [`Any file`](#scopes)
* **Type**: string, one of:
  * `"bash"`: Claude Code runs your `!` commands in Bash
  * `"powershell"`: Claude Code runs your `!` commands in PowerShell
* **Default**: `"bash"`, or `"powershell"` on Windows when Bash isn't available

```json settings.json theme={null}
{
  "defaultShell": "powershell"
}
```

If the shell you name isn't available, Claude Code uses the other one: `"powershell"` falls back to Bash when the PowerShell tool is off, and `"bash"` falls back to PowerShell when Bash isn't installed.

### `dialogExpiry`

Set the deadline for dialogs Claude Code [forwards to a remote client](/docs/en/remote-control#limitations), such as a Remote Control or SDK host, and for the approval dialog for a [held cross-session message](/docs/en/cross-session-messaging#control-inbound-messages). Requires Claude Code v2.1.224 or later. On Claude Code v2.1.236 or later, the same deadline applies to the mid-session [Fable usage-credits consent prompt](/docs/en/model-config#fable-and-usage-credits) in some sessions.

When no answer arrives before the deadline, Claude Code cancels the dialog and continues with its no-action default, or ends the turn for the Fable prompt.

* **Scope**: [`User or managed`](#scopes)
* **Type**: string, one of `"60s"`, `"5m"`, `"10m"`, or `"never"`, which disables the deadline
* **Default**: `"5m"`
* **Per-session overrides**: [`CLAUDE_CODE_USER_DIALOG_TIMEOUT_MS`](/docs/en/env-vars) takes precedence over this key for one session

```json settings.json theme={null}
{
  "dialogExpiry": "10m"
}
```

Permission prompts and [`AskUserQuestion`](/docs/en/tools-reference#askuserquestion-tool-behavior) questions use their own flows and aren't governed by this deadline. Appears in `/config` as **Dialog expiry**, which writes this key to user settings; the row requires Claude Code v2.1.232 or later, and Claude Code hides it while managed settings or the `--settings` flag set the key.

### `editorMode`

Choose the key binding mode for the input prompt.

* **Scope**: [`Any file`](#scopes)
* **Type**: string, one of:
  * `"normal"`: standard key bindings in the prompt input
  * `"vim"`: vim-style editing with NORMAL, INSERT, and VISUAL modes
* **Default**: `"normal"`

```json settings.json theme={null}
{
  "editorMode": "vim"
}
```

Appears in `/config` as **Editor mode**, which writes this key to user settings.

### `emojiCompletionEnabled`

Show emoji suggestions when you type `:` plus a shortcode in the prompt input, and replace a completed shortcode such as `:heart:` with its emoji. Set it to `false` to turn off both.

* **Scope**: [`Any file`](#scopes)
* **Type**: Boolean
  * `true`: Claude Code shows emoji suggestions after `:` and replaces a completed shortcode with its emoji
  * `false`: Claude Code neither suggests emoji nor replaces shortcodes
* **Default**: `true`

```json settings.json theme={null}
{
  "emojiCompletionEnabled": false
}
```

See [Emoji shortcodes](/docs/en/interactive-mode#emoji-shortcodes).

### `fileSuggestion`

Run your own command to supply `@` file path autocomplete instead of the built-in file suggestion. The built-in suggestion uses fast filesystem traversal; a large monorepo may do better with project-specific indexing such as a pre-built file index.

* **Scope**: [`Any file`](#scopes). Under the [status line and file suggestion gates](#status-line-and-file-suggestion-gates), Claude Code turns the command off or runs only a managed value, and skips yours without warning.
* **Type**: object with `type`, always `"command"`, and `command`, the shell command to run
* **Default**: unset, so Claude Code uses the built-in file suggestion

```json settings.json theme={null}
{
  "fileSuggestion": {
    "type": "command",
    "command": "~/.claude/file-suggestion.sh"
  }
}
```

After you save this, type `@` followed by part of a path in the prompt: the suggestions come from your command's output.

#### Command input and output

Claude Code runs the command with the same environment variables as [hooks](/docs/en/hooks), including `CLAUDE_PROJECT_DIR`, and stops waiting after five seconds. The command receives JSON on stdin with a `query` field holding what you've typed so far:

```json theme={null}
{"query": "src/comp"}
```

Print newline-separated file paths to stdout. Claude Code shows at most 15:

```text theme={null}
src/components/Button.tsx
src/components/Modal.tsx
src/components/Form.tsx
```

The following script reads the query and hands it to a repository file index:

```bash theme={null}
#!/bin/bash
query=$(cat | jq -r '.query')
# Replace your-repo-file-index with your own file search command
your-repo-file-index --query "$query" | head -20
```

### `footerLinksRegexes`

Render extra clickable badges in the footer below the input box when a regex matches turn output: tool results, including file contents and fetched pages, and Claude's own responses. Use it to turn IDs printed by project CLIs, such as review tools and issue trackers, into session links.

* **Scope**: [`User or managed`](#scopes)
* **Type**: array of objects, each with `type` set to `"regex"`, a `pattern` regex, a `url` template, and an optional `label`; `{name}` placeholders in `url` and `label` are filled from named capture groups in `pattern`
* **Default**: unset, so no badges render

This example matches issue keys such as `PROJ-1234` and builds each link from the captured key:

```json settings.json theme={null}
{
  "footerLinksRegexes": [
    {
      "type": "regex",
      "pattern": "\\b(?<key>PROJ-\\d+)\\b",
      "url": "https://issues.example.com/browse/{key}",
      "label": "{key}"
    }
  ]
}
```

With this configured, when `PROJ-1234` appears in a tool result or in Claude's reply, a `PROJ-1234` badge appears in the footer linking to `https://issues.example.com/browse/PROJ-1234`.

#### Badge constraints

Each entry's URL, label, and badge count are bounded as follows:

| Constraint | Behavior |
| :- | :- |
| URL origin | Captured values are URL-encoded and the constructed URL must share the template's literal origin. A capture can fill a path segment or query value but can't change where the link points |
| URL length | Constructed URLs longer than 2048 characters are dropped |
| URL scheme | Must be `https`, `http`, or a recognized editor or workspace deep-link scheme: `vscode`, `vscode-insiders`, `cursor`, `windsurf`, `zed`, `jetbrains`, `idea`, `slack`, `linear`, `notion`, `figma` |
| Label | Defaults to the matched text and is truncated to 28 display columns |
| Badge count | At most 5 badges render. The oldest is displaced by newer matches and `/clear` removes them |

When a turn completes, Claude Code matches each entry's `pattern` regex against the turn output on the main thread, so a slow regex blocks the UI until it finishes. Nested quantifiers such as `(a+)+$` can take exponentially long against certain inputs and freeze the session, so keep each `pattern` linear and avoid nesting `+` or `*`.

Footer badges render alongside a [custom status line](/docs/en/statusline) when one is configured. Use a status line for a script-driven row that computes its own content from session data, and footer badges to turn IDs from the conversation into links without a script.

### `keybindingFlavor`

> [!WARNING]
>
> Deprecated since v2.1.261 and has no effect. The prompt's word-editing keys always [follow readline conventions](/docs/en/interactive-mode#make-ctrl-w-delete-back-to-whitespace), as in Bash. Claude Code still accepts `keybindingFlavor`, so a settings file that sets it stays valid.

In v2.1.238 through v2.1.260, setting it to `"readline"` made `Ctrl+W` delete back to the previous whitespace instead of only the previous word.

* **Scope**: [`Any file`](#scopes)
* **Type**: string, `"classic"` or `"readline"`
* **Default**: unset

### `maxProseWidth`

Cap the width of the prose in Claude's responses so lines stay readable in a wide terminal. Paragraphs, headings, lists, and blockquotes wrap within this many columns, while tables and code blocks keep the full terminal width. Requires Claude Code v2.1.282 or later.

* **Scope**: [`Any file`](#scopes)
* **Type**: number of terminal columns, a whole number, minimum `40`. Claude Code ignores any other value
* **Default**: unset, so prose wraps at the terminal edge

```json settings.json theme={null}
{
  "maxProseWidth": 80
}
```

### `prefersReducedMotion`

Reduce or turn off interface animations such as the spinner, shimmer, and flash effects. Appears in `/config` as **Reduce motion**.

* **Scope**: [`Any file`](#scopes)
* **Type**: Boolean
  * `true`: Claude Code reduces or turns off interface animations such as the spinner, shimmer, and flash effects
  * `false`: the same as unset; Claude Code shows its animations
* **Default**: `false`

```json settings.json theme={null}
{
  "prefersReducedMotion": true
}
```

### `promptSuggestionEnabled`

Show or hide [prompt suggestions](/docs/en/interactive-mode#prompt-suggestions), the grayed-out predictions that appear in your prompt input. Set it to `false`, or turn off **Prompt suggestions** in `/config`, to hide them.

* **Scope**: [`Any file`](#scopes)
* **Type**: Boolean
  * `true`: you see prompt suggestions in your prompt input
  * `false`: Claude Code hides prompt suggestions
* **Default**: `true`
* **Per-session overrides**: [`CLAUDE_CODE_ENABLE_PROMPT_SUGGESTION`](/docs/en/env-vars) takes precedence over this key for one session

```json settings.json theme={null}
{
  "promptSuggestionEnabled": false
}
```

Prompt suggestions need a claude.ai or Console account with telemetry on. On Amazon Bedrock, Google Cloud's Agent Platform, and Microsoft Foundry, or with telemetry turned off, such as by [`DISABLE_TELEMETRY`](/docs/en/env-vars), this key has no effect and only `CLAUDE_CODE_ENABLE_PROMPT_SUGGESTION=1` turns them on.

### `respectGitignore`

Control whether the `@` file picker leaves out files that match `.gitignore` patterns. Appears in `/config` as **Respect .gitignore in file picker**.

* **Scope**: [`Any file`](#scopes). When no settings file sets it, Claude Code falls back to `respectGitignore` in `~/.claude.json`, which the `/config` toggle writes.
* **Type**: Boolean
  * `true`: the `@` file picker's search skips untracked files that match `.gitignore` patterns. The `@` file picker can still suggest an ignored file, such as when you type a path that starts with `./`
  * `false`: the `@` file picker includes files that match `.gitignore` patterns
* **Default**: `true`

```json settings.json theme={null}
{
  "respectGitignore": false
}
```

### `respondToBashCommands`

Choose whether Claude responds after you run a shell command with the [`!` prefix](/docs/en/interactive-mode#shell-mode-with-prefix) in the input box. By default, Claude Code adds the command's output to the conversation and Claude replies to it. Set this key to `false` to add the output to context without a reply, so you can run several commands and ask about them together.

* **Scope**: [`Any file`](#scopes)
* **Type**: Boolean
  * `true`: Claude Code adds the command's output to the conversation and Claude replies to it
  * `false`: Claude Code adds the output to context without a reply
* **Default**: `true`

```json settings.json theme={null}
{
  "respondToBashCommands": false
}
```

See [Shell mode with `!` prefix](/docs/en/interactive-mode#shell-mode-with-prefix).

### `showClearContextOnPlanAccept`

When Claude finishes a plan in [plan mode](/docs/en/permission-modes#review-and-approve-a-plan), it shows an approval menu. Planning can use a lot of context, so this key adds a first option to that menu, **Yes, clear context and …**, that approves the plan, clears the conversation context, and starts implementing from the plan alone. The rest of the label names the permission mode the session continues in, and shows how much of your context the planning used.

* **Scope**: [`Any file`](#scopes)
* **Type**: Boolean
  * `true`: the plan approval menu gets a first option, **Yes, clear context and …**, that approves the plan and clears the conversation context
  * `false`: the plan approval menu shows no clear-context option
* **Default**: `false`

```json settings.json theme={null}
{
  "showClearContextOnPlanAccept": true
}
```

### `showTurnDuration`

Show or hide the turn duration message after each response, such as "Cooked for 1m 6s · done 6:05 PM". The clock after "done" shows when the turn finished; [`timeFormat`](#timeformat) and [`timeZone`](#timezone) control its format and zone. Appears in `/config` as **Show turn duration**.

* **Scope**: [`Any file`](#scopes). A value in `~/.claude.json` from an older version applies when no settings file sets it.
* **Type**: Boolean
  * `true`: you see the turn duration message after each response
  * `false`: Claude Code hides the turn duration message
* **Default**: `true`

```json settings.json theme={null}
{
  "showTurnDuration": false
}
```

### `spellcheck`

Underline misspelled words in the prompt input as you type, using a spell checker you install. Claude Code checks only the text in the input box. [Check spelling as you type](/docs/en/interactive-mode#check-spelling-as-you-type) covers installing aspell, hunspell, or ispell and what the checker covers.

* **Scope**: [`User or managed`](#scopes). The block from the highest tier that sets it applies as a whole.
* **Type**: object with `enabled` (Boolean), `checker` (`"aspell"`, `"hunspell"`, `"ispell"`, or `"auto"`), `language` (string, passed to the checker as its dictionary name), and `color` (string, a terminal color name, `#rrggbb`, `rgb(r,g,b)`, `ansi256(n)`, or `ansi:<name>`)
* **Default**: unset, so spell checking is off; `checker` defaults to `"auto"`, the first of the three found on `PATH`; `language` defaults to the checker's own dictionary; `color` defaults to the theme's error color

```json settings.json theme={null}
{
  "spellcheck": { "enabled": true, "language": "en_GB" }
}
```

### `spinnerTipsEnabled`

While Claude works, the spinner line rotates through short tips about Claude Code features, such as "Use plan mode to prepare for a complex request before making changes." Set this key to `false` to hide them. Appears in `/config` as **Show tips**.

* **Scope**: [`Any file`](#scopes)
* **Type**: Boolean
  * `true`: you see tips in the spinner while Claude is working
  * `false`: Claude Code hides spinner tips
* **Default**: `true`

```json settings.json theme={null}
{
  "spinnerTipsEnabled": false
}
```

### `spinnerTipsOverride`

Add your own tips to the [spinner tips](#spinnertipsenabled) that Claude Code shows while Claude works, or replace the built-in tips with yours. Claude Code puts your tips in the same rotation as the built-in ones.

If you set [`spinnerTipsEnabled`](#spinnertipsenabled) to `false`, Claude Code hides all tips.

* **Scope**: [`Any file`](#scopes). Claude Code honors tip objects, `tipsFile`, `label`, and `excludeDefault` from user settings, the `--settings` flag, and managed settings; from project and local settings it reads plain string tips only.
* **Type**: object with `tips`, `tipsFile`, `label`, and `excludeDefault` fields, each optional
* **Default**: unset, so Claude Code shows only the built-in tips

Tip objects, `tipsFile`, `label`, and the Scope line's rule that project and local settings contribute plain strings only require Claude Code v2.1.247 or later.

Each `tips` entry is a plain string or an object with these fields:

| Field | Required | Description |
| :- | :- | :- |
| `id` | Yes | Up to 64 letters, digits, `.`, `_`, or `-`. Claude Code keys the tip's show history on it, so the tip's cooldown survives reordering the list. Of two entries with the same id, Claude Code uses the first |
| `text` | Yes | The tip, one line of up to 500 characters. Claude Code strips ANSI escapes and control characters and collapses whitespace |
| `cooldownSessions` | No | Sessions Claude Code waits before showing the tip again, `0` to `1000`, default `0` |
| `priority` | No | Order among tips that have gone unshown equally long, higher first, `-10` to `10`, default `0` |

Claude Code reads a plain string as a tip with those defaults and a position-based id, so its show history resets when you reorder the list. Give a tip an `id` to keep its history across edits.

Claude Code reads at most 200 tips across `tips` and `tipsFile`, and drops an invalid entry with a debug warning instead of rejecting the settings file.

Use the remaining fields to name a tips file, set the prefix, and hide the built-in tips:

* `tipsFile`: an absolute or `~/` path to a local JSON file holding an array of the same entries, or an object with a `tips` array, up to 256 KB. Claude Code reads the file once per process, so it loads your edits at the next start. You can't set it through [server-managed settings](/docs/en/server-managed-settings); deploy inline `tips` there, or deploy the path in an on-disk `managed-settings.json`.
* `label`: the prefix Claude Code shows before tips from user, `--settings`, and managed settings, up to 40 characters. The default is `Tip`, the same prefix as the built-in tips, and tips from project and local settings always use it.
* `excludeDefault`: set it to `true` to hide the built-in tips and show only yours. When Claude Code can't load any of your tips, for example because `tipsFile` doesn't exist or every entry is invalid, it keeps the built-in rotation instead of an empty spinner.

When more than one settings file sets the key, Claude Code shows tips from all of them and takes `tipsFile`, `label`, and `excludeDefault` from whichever of managed settings, the `--settings` flag, and user settings is the highest-precedence one that sets each.

This example, in your user settings, adds a plain string tip and an object tip to the rotation under the `Acme tip` prefix:

```json settings.json theme={null}
{
  "spinnerTipsOverride": {
    "label": "Acme tip",
    "tips": [
      "Run /review before opening a PR",
      {
        "id": "gateway-errors",
        "text": "Seeing 5xx errors? Check the gateway status page first",
        "cooldownSessions": 5,
        "priority": 2
      }
    ]
  }
}
```

Each field in the example changes one thing about how Claude Code shows the tips:

* `label`: Claude Code shows both tips as `Acme tip: ...` instead of `Tip: ...`.
* The plain string: Claude Code gives it the defaults, so it can come up again in the very next session.
* `id`: Claude Code keys the second tip's show history on `gateway-errors`, so its cooldown still applies after you add or reorder tips.
* `cooldownSessions`: after Claude Code shows the `gateway-errors` tip, it doesn't show that tip again until five sessions later.
* `priority`: when the `gateway-errors` tip and another tip have gone unshown for the same number of sessions, for example when neither has been shown yet, Claude Code shows `gateway-errors` first. The plain string has the default priority, `0`.

While Claude works, Claude Code shows your tips in the spinner with your prefix, such as `Acme tip: Run /review before opening a PR`.

### `spinnerVerbs`

While a turn is in progress, the spinner shows a rotating verb such as "Accomplishing", "Architecting", or "Baking". Use this key to add your own verbs to that rotation or replace the built-in list with yours.

* **Scope**: [`Any file`](#scopes)
* **Type**: object with a `verbs` array of strings and `mode`, one of:
  * `"append"`: Claude Code adds your verbs to the built-in set
  * `"replace"`: Claude Code shows only your verbs
* **Default**: unset, so Claude Code uses the built-in verbs

This example adds two verbs to the built-in set:

```json settings.json theme={null}
{
  "spinnerVerbs": {
    "mode": "append",
    "verbs": ["Pondering", "Crafting"]
  }
}
```

In `"replace"` mode with an empty `verbs` array, Claude Code keeps the built-in verbs.

### `statusLine`

Run your own command to render a [status line](/docs/en/statusline) below the prompt with context such as the model, cost, or git branch. Optional fields adjust spacing, add periodic re-runs, and hide the built-in vim mode indicator when your script renders `vim.mode` itself.

* **Scope**: [`Any file`](#scopes). When [`allowManagedHooksOnly`](#allowmanagedhooksonly) is on, or [`disableAllHooks`](#disableallhooks) is set outside managed settings, only the managed settings value runs.
* **Type**: object with `type` set to `"command"` and a `command` string, plus optional `padding` as a number of characters, `refreshInterval` as a number of seconds, minimum `1`, and `hideVimModeIndicator` as a Boolean
* **Default**: unset, so no status line

This example prints the model name and context usage, and adds two characters of horizontal spacing:

```json settings.json theme={null}
{
  "statusLine": {
    "type": "command",
    "command": "jq -r '\"[\\(.model.display_name)] \\(.context_window.used_percentage // 0)% context\"'",
    "padding": 2
  }
}
```

The example needs [`jq`](https://jqlang.org/) installed and runs in a shell. For PowerShell and Git Bash equivalents, see [Windows configuration](/docs/en/statusline#windows-configuration); for the full setup, see [Manually configure a status line](/docs/en/statusline#manually-configure-a-status-line).

### `syntaxHighlightingDisabled`

Claude Code colors code by language in the diffs, code blocks, and file previews it shows in the terminal, with its built-in highlighter. Set this key to `true` to show them as plain text instead, for example if the colors clash with your terminal theme or slow a screen reader.

* **Scope**: [`Any file`](#scopes)
* **Type**: Boolean
  * `true`: Claude Code turns off syntax highlighting in diffs, code blocks, and file previews
  * `false`: Claude Code highlights syntax
* **Default**: `false`

```json settings.json theme={null}
{
  "syntaxHighlightingDisabled": true
}
```

### `terminalProgressBarEnabled`

Some terminals can show a progress indicator on the tab or in the taskbar for the program running in them. While Claude is working, Claude Code reports an in-progress state to the terminal, so you can see from another tab or window whether the session is still busy. The indicator stays visible after the turn ends while [background subagents](/docs/en/sub-agents#run-subagents-in-foreground-or-background) or [dynamic workflows](/docs/en/workflows) are still running, and clears once the session is idle.

Claude Code reports it only in terminals that support the indicator: ConEmu, Ghostty 1.2.0 or later, and iTerm2 3.6.6 or later. Set this key to `false` to stop Claude Code from reporting it. Appears in `/config` as **Terminal progress bar**.

* **Scope**: [`Any file`](#scopes). A value in `~/.claude.json` from an older version applies when no settings file sets it.
* **Type**: Boolean
  * `true`: you see the terminal progress bar in terminals that support it
  * `false`: Claude Code hides the terminal progress bar
* **Default**: `true`

```json settings.json theme={null}
{
  "terminalProgressBarEnabled": false
}
```

### `terminalTitleFromRename`

Claude Code sets your terminal tab's title. By default it uses a title it generates from the conversation, and once you give the session a [name](/docs/en/sessions#name-your-sessions) with `/rename` or `--name`, the tab shows that name instead. Set this key to `false` to keep the generated title on the tab after you name the session. The name itself still applies, so `/resume <name>` and the session picker find it.

* **Scope**: [`Any file`](#scopes)
* **Type**: Boolean
  * `true`: the terminal tab title shows the session name you set
  * `false`: the tab keeps the title Claude Code generates from your conversation
* **Default**: `true`

```json settings.json theme={null}
{
  "terminalTitleFromRename": false
}
```

To stop Claude Code from updating the terminal title at all, set [`CLAUDE_CODE_DISABLE_TERMINAL_TITLE`](/docs/en/env-vars) to `1` instead.

### `theme`

Pick the color theme for the interface. Appears in `/config` as **Theme**.

* **Scope**: [`Any file`](#scopes). A value in `~/.claude.json` from an older version applies when no settings file sets it.
* **Type**: string, one of:
  * `"auto"`: matches your terminal's light or dark background
  * `"dark"`: the dark theme
  * `"light"`: the light theme
  * `"dark-daltonized"`: the dark theme with colorblind-friendly colors
  * `"light-daltonized"`: the light theme with colorblind-friendly colors
  * `"dark-ansi"`: the dark theme using only your terminal's ANSI color palette
  * `"light-ansi"`: the light theme using only your terminal's ANSI color palette
  * `"custom:<slug>"` or `"custom:<plugin-name>:<slug>"`: a custom theme from `~/.claude/themes/` or a plugin
* **Default**: `"auto"` until you finish first-run setup, which saves the theme you pick, and `"dark"` after that when no value is set

```json settings.json theme={null}
{
  "theme": "light-daltonized"
}
```

See [Create a custom theme](/docs/en/terminal-config#create-a-custom-theme).

### `timeFormat`

Choose how Claude Code writes the times it shows in the interface, such as the `done 6:05 PM` at the end of each turn duration message and the timestamps in the [transcript viewer](/docs/en/interactive-mode#transcript-viewer). To pick a preset, run `/config` and set **Time format**. Requires Claude Code v2.1.257 or later.

* **Scope**: [`Any file`](#scopes)
* **Type**: string, one of:
  * `"auto"`: the same as unset; each time keeps its built-in format, which follows your locale on the turn duration message
  * `"12-hour"`: a 12-hour clock
  * `"24-hour"`: a 24-hour clock
  * `"24-hour-utc"`: a 24-hour clock in UTC with `Z` after the minutes, such as `18:05Z`; Claude Code ignores [`timeZone`](#timezone) for this preset
  * A strftime pattern such as `"%H:%M"`: Claude Code writes each time with the pattern. Any value that contains a `%` is a pattern, and any other value outside the presets counts as `"auto"`
* **Default**: `"auto"`

```json settings.json theme={null}
{
  "timeFormat": "24-hour"
}
```

`/config` offers only the presets, so to use a strftime pattern, add the key to a settings file. This example shows each time as a two-digit 24-hour clock:

```json settings.json theme={null}
{
  "timeFormat": "%H:%M"
}
```

The turn duration message and the transcript viewer then show times such as `18:05`. In the transcript viewer, the pattern is the whole timestamp, so add date directives when you want the date there. This example puts the date in front of the clock:

```json settings.json theme={null}
{
  "timeFormat": "%Y-%m-%d %H:%M"
}
```

The same surfaces then show times such as `2026-09-01 18:05`.

### `timeZone`

Show the times in the interface in a time zone other than your system's. Set it to an [IANA time zone name](https://www.iana.org/time-zones), such as `"UTC"` or `"Europe/Dublin"`. The times that [`timeFormat`](#timeformat) controls then show in this zone. If `timeFormat` is `"24-hour-utc"`, times stay in UTC and Claude Code ignores this key. `/config` has no row for this key, so set it in a settings file. Requires Claude Code v2.1.257 or later.

* **Scope**: [`Any file`](#scopes)
* **Type**: string, an IANA time zone name. When Claude Code doesn't recognize the name, it uses your system time zone
* **Default**: unset, so times show in your system time zone

```json settings.json theme={null}
{
  "timeZone": "Europe/Dublin"
}
```

### `tui`

Choose the terminal UI renderer. Use `"fullscreen"` for the flicker-free [alt-screen renderer](/docs/en/fullscreen) with virtualized scrollback, or `"default"` for the classic main-screen renderer. Running `/tui fullscreen` or `/tui default` writes this key for you.

* **Scope**: [`Any file`](#scopes)
* **Type**: string, one of:
  * `"default"`: the classic main-screen renderer
  * `"fullscreen"`: the flicker-free alt-screen renderer with virtualized scrollback
* **Default**: unset, so Claude Code [picks the renderer for you](/docs/en/fullscreen#fullscreen-by-default)
* **Per-session overrides**: [`CLAUDE_CODE_NO_FLICKER`](/docs/en/env-vars) and [`CLAUDE_CODE_DISABLE_ALTERNATE_SCREEN`](/docs/en/env-vars) take precedence over this key for one session: `CLAUDE_CODE_NO_FLICKER=1` turns fullscreen on, and `CLAUDE_CODE_NO_FLICKER=0` or `CLAUDE_CODE_DISABLE_ALTERNATE_SCREEN=1` turns it off; when both are set, Claude Code turns it off

```json settings.json theme={null}
{
  "tui": "fullscreen"
}
```

Under tmux `-CC` or over SSH to Windows, Claude Code keeps the classic renderer unless you set `CLAUDE_CODE_NO_FLICKER=1`. Background sessions opened from [agent view](/docs/en/agent-view) always use the fullscreen renderer regardless of this setting.

### `verbose`

By default, the transcript collapses each tool call to a short summary, such as the command Claude ran and a line count of its output, and you press `Ctrl+O` to switch the whole transcript to the expanded view when you want the details. Set this key to `true` to show every tool call's full input and output inline as it happens, which is useful when you're debugging a hook, an MCP server, or a long shell command. Appears in `/config` as **Verbose output**.

* **Scope**: [`Any file`](#scopes). A value in `~/.claude.json` from an older version applies when no settings file sets it.
* **Type**: Boolean
  * `true`: you see full tool output
  * `false`: you see truncated summaries of tool output
* **Default**: `false`
* **Per-session overrides**: [`--verbose`](/docs/en/cli-reference#cli-flags) takes precedence over this key for one session

```json settings.json theme={null}
{
  "verbose": true
}
```

A [`viewMode`](#viewmode) value or a sticky `/focus` selection overrides this key every session.

### `viewMode`

Set the transcript view Claude Code starts in: `"default"`, `"verbose"`, or `"focus"`. When set, it overrides both the sticky `/focus` selection and the [`verbose`](#verbose) setting.

* **Scope**: [`Any file`](#scopes)
* **Type**: string, one of:
  * `"default"`: the normal transcript with truncated tool output
  * `"verbose"`: the transcript with full tool output
  * `"focus"`: only your last prompt, a one-line summary of tool calls with edit diffstats, and the final response. In the terminal, focus view needs the [fullscreen renderer](#tui)
* **Default**: unset, so the `verbose` setting and your last `/focus` choice apply
* **Per-session overrides**: [`--verbose`](/docs/en/cli-reference#cli-flags) takes precedence over this key for one session

```json settings.json theme={null}
{
  "viewMode": "focus"
}
```

### `vimInsertModeRemaps`

Map two-key INSERT-mode sequences to Escape in [vim editor mode](/docs/en/interactive-mode#vim-editor-mode). Each key is exactly two printable characters typed in sequence, and `"<Esc>"` is the only supported target; Claude Code ignores other entries.

* **Scope**: [`User or managed`](#scopes). A repository can't remap your keystrokes.
* **Type**: object mapping a two-character sequence to `"<Esc>"`
* **Default**: unset

```json settings.json theme={null}
{
  "vimInsertModeRemaps": {
    "jj": "<Esc>"
  }
}
```

Has no effect unless `editorMode` is `"vim"`. See [Remap INSERT-mode key sequences](/docs/en/interactive-mode#remap-insert-mode-key-sequences).

### `voice`

Turn on [voice dictation](/docs/en/voice-dictation) and choose how the dictation key behaves. Claude Code writes this object for you when you run `/voice`.

* **Scope**: [`Any file`](#scopes)
* **Type**: object with `enabled` as a Boolean, `autoSubmit` as a Boolean that applies in hold mode only, and `mode`, one of:
  * `"hold"`: you hold the dictation key while speaking and release it to stop
  * `"tap"`: you tap the key once to start recording and again to send
* **Default**: unset, so dictation is off; when `enabled` is `true` and `mode` is unset, Claude Code uses `"hold"`

This example turns dictation on and makes the key tap once to start recording and again to send:

```json settings.json theme={null}
{
  "voice": {
    "enabled": true,
    "mode": "tap"
  }
}
```

`autoSubmit` sends the prompt when you release the key in hold mode. Voice dictation requires a claude.ai account.

### `voiceEnabled`

> [!WARNING]
>
> Deprecated since v2.1.92, when the [`voice`](#voice) object replaced it. Claude Code still reads it so older settings files keep working, but new configurations should set `voice.enabled`.

Turn voice dictation on with the single Boolean form that predates the `voice` object. When both are set, `voice.enabled` applies.

* **Scope**: [`Any file`](#scopes)
* **Type**: Boolean
  * `true`: voice dictation is on when you're logged in with a claude.ai account and your organization's policy allows voice, unless `voice.enabled` is set
  * `false`: voice dictation is off, unless `voice.enabled` is set
* **Default**: unset

```json settings.json theme={null}
{
  "voiceEnabled": true
}
```

### `wheelScrollAccelerationEnabled`

Accelerate mouse-wheel scroll speed during fast scrolls in [fullscreen rendering](/docs/en/fullscreen#mouse-wheel-scrolling). Set it to `false` for a constant scroll rate per wheel notch.

* **Scope**: [`Any file`](#scopes)
* **Type**: Boolean
  * `true`: Claude Code accelerates mouse-wheel scroll speed during fast scrolls
  * `false`: Claude Code scrolls at a constant rate per wheel notch
* **Default**: `true`

```json settings.json theme={null}
{
  "wheelScrollAccelerationEnabled": false
}
```

## Git and attribution

Control the attribution Claude Code adds to commits and pull requests and how it works with git.

### `attribution`

Customize the attribution Claude Code adds to git commits and pull requests. Commits get a [git trailer](https://git-scm.com/docs/git-interpret-trailers) such as `Co-Authored-By` by default; pull request descriptions get plain text. Set each part separately with the sub-keys below.

* **Scope**: [`Any file`](#scopes)
* **Type**: object with `commit` and `pr` strings and a `sessionUrl` Boolean, or `false` to turn off all three. The `false` value requires Claude Code v2.1.281 or later; earlier versions reject it and [skip the whole user, project, or local settings file](/docs/en/settings#fix-a-broken-settings-file) that holds it
* **Default**: unset, so Claude Code uses the standard attribution shown under each sub-key

To turn off the commit trailer, pull request text, and session link that Claude Code adds, set `attribution` to `false`. In a settings file that earlier versions also read, set [`commit`](#attribution-commit) and [`pr`](#attribution-pr) to empty strings and [`sessionUrl`](#attribution-sessionurl) to `false` instead.

For the text Claude Code adds, this example replaces the commit attribution, removes the pull request attribution, and drops the session link:

```json settings.json theme={null}
{
  "attribution": {
    "commit": "Generated with AI\n\nCo-Authored-By: AI <ai@example.com>",
    "pr": "",
    "sessionUrl": false
  }
}
```

Once you set `commit` or `pr`, Claude Code ignores the deprecated `includeCoAuthoredBy` setting and uses its default text for whichever of the two you left unset.

Claude Code tells Claude that your own instructions about attribution, such as a CLAUDE.md or [memory](/docs/en/memory) rule, take precedence over these commit and PR lines, unless the line is set in [managed settings](/docs/en/managed-settings).

### `includeCoAuthoredBy`

> [!WARNING]
>
> Deprecated since v2.0.62, when [`attribution`](#attribution) replaced it. Claude Code still reads it, but new configurations should set `attribution`.

Claude Code still honors `includeCoAuthoredBy: false` from settings files that predate `attribution`, but ignores it once you set `attribution.commit` or `attribution.pr`.

* **Scope**: [`Any file`](#scopes)
* **Type**: Boolean
  * `true`: the same as unset; Claude Code adds the commit trailer and the pull request attribution text
  * `false`: Claude Code omits both the commit trailer and the pull request attribution text, unless `attribution` sets `commit` or `pr`, in which case the [`attribution`](#attribution) rules apply
* **Default**: `true`

```json settings.json theme={null}
{
  "includeCoAuthoredBy": false
}
```

### `includeGitInstructions`

Claude Code gives Claude two git-related pieces of context:

* **Built-in instructions**: how to write commits and pull requests, in the Bash tool's description
* **Git status snapshot**: the current branch, the main branch, your git `user.name` value, `git status` output, and recent commits, read when a conversation starts

Set this key to `false` to leave both out, for example when you use your own git workflow skills.

* **Scope**: [`Any file`](#scopes)
* **Type**: Boolean
  * `true`: Claude Code includes its built-in commit and pull request workflow instructions and the git status snapshot. Cloud sessions never include the snapshot
  * `false`: Claude Code leaves both out
* **Default**: `true`
* **Per-session overrides**: [`CLAUDE_CODE_DISABLE_GIT_INSTRUCTIONS`](/docs/en/env-vars) takes precedence over this key for one session

```json settings.json theme={null}
{
  "includeGitInstructions": false
}
```

If you replace the system prompt in [non-interactive mode](/docs/en/headless) or the Agent SDK, the session starts without the snapshot even when this key is `true`:

* **`-p` runs**: you replace the prompt when you pass [`--system-prompt`](/docs/en/cli-reference#system-prompt-flags) or `--system-prompt-file`. You also replace it when you run a custom agent with its own prompt, selected with [`--agent`](/docs/en/sub-agents#invoke-subagents-explicitly) or the [`agent`](#agent) setting. Outside [bare mode](/docs/en/headless#start-faster-with-bare-mode), to keep the snapshot, run without a custom agent and add your instructions with [`--append-system-prompt`](/docs/en/cli-reference#system-prompt-flags) instead of replacing the prompt.
* **[Agent SDK](/docs/en/agent-sdk/modifying-system-prompts)**: you replace the prompt with a custom system prompt or a custom main-thread agent. If you set no system prompt, the SDK uses its minimal default and the session starts without the snapshot too. Outside [bare mode](/docs/en/headless#start-faster-with-bare-mode), to keep the snapshot, use the `claude_code` preset without a custom `agent`.

### `prUrlTemplate`

Point the PR links Claude Code renders, in the footer badge and in tool-result summaries, at an internal code-review tool instead of `github.com`. Claude Code substitutes `{host}`, `{owner}`, `{repo}`, `{number}`, and `{url}` from the PR URL. [GitLab merge request](/docs/en/interactive-mode#gitlab-merge-requests) links on both surfaces keep their GitLab URL.

* **Scope**: [`Any file`](#scopes)
* **Type**: string, a URL template using any of the five placeholders
* **Default**: unset

```json settings.json theme={null}
{
  "prUrlTemplate": "https://reviews.example.com/{owner}/{repo}/pull/{number}"
}
```

Claude Code applies the template only to the links it renders itself; a PR number Claude writes in a message, such as `#123`, stays as Claude wrote it. A URL that doesn't have the `/pull/<number>` shape is left unchanged.

### `attribution.commit`

Set the attribution text Claude Code adds to git commits, including any trailers. Set it to an empty string to hide commit attribution.

* **Scope**: [`Any file`](#scopes)
* **Type**: string
* **Default**: unset, so Claude Code adds `Co-Authored-By: <name> <noreply@anthropic.com>`. `<name>` is the model name, such as `Claude Sonnet 5`. When a [subagent](/docs/en/sub-agents) makes the commit, the trailer names the subagent's model.
  * When Claude Code recognizes the model as a Claude model but can't confirm its exact version, it writes `Claude` alone.
  * When it can't match the model ID to any Claude model, such as a third-party model served through a custom [`ANTHROPIC_BASE_URL`](/docs/en/env-vars), it writes `Claude Code`.

This example replaces the default trailer with a custom line and a custom `Co-Authored-By` trailer:

```json settings.json theme={null}
{
  "attribution": {
    "commit": "Generated with AI\n\nCo-Authored-By: AI <ai@example.com>"
  }
}
```

### `attribution.pr`

Set the attribution text Claude Code adds to pull request descriptions. Set it to an empty string to hide that text.

* **Scope**: [`Any file`](#scopes)
* **Type**: string
* **Default**: unset, so Claude Code adds `🤖 Generated with [Claude Code](https://claude.com/claude-code)`

```json settings.json theme={null}
{
  "attribution": {
    "pr": ""
  }
}
```

### `attribution.sessionUrl`

Choose whether Claude Code tells Claude to add the claude.ai session link to commits and pull requests from a [cloud](/docs/en/claude-code-on-the-web) or [Remote Control](/docs/en/remote-control) session. The setting covers a `Claude-Session` trailer on commits and a URL in pull request descriptions. Set it to `false` to omit the link.

* **Scope**: [`Any file`](#scopes)
* **Type**: Boolean
  * `true`: Claude Code tells Claude to add the link
  * `false`: Claude Code omits the link
* **Default**: `true`

```json settings.json theme={null}
{
  "attribution": {
    "sessionUrl": false
  }
}
```

## Hooks and automation

Register hooks, restrict which hooks run, and control workflows. For hook events and payloads, see the [hooks reference](/docs/en/hooks).

### `allowedHttpHookUrls`

Limit which URLs [HTTP hooks](/docs/en/hooks#http-hook-fields) can target. Set this key in managed settings to cover hooks your organization deploys, or in any settings file to cover other hooks. Claude Code runs a covered hook only if its URL matches a pattern in the list merged across settings files.

* **Scope**: [`Any file`](#scopes). Arrays merge across settings files.
* **Type**: array of URL patterns, with `*` as a wildcard
* **Default**: unset, so any URL is allowed

This example allows any URL under `https://hooks.example.com/` and any `http://localhost` URL:

```json settings.json theme={null}
{
  "allowedHttpHookUrls": ["https://hooks.example.com/*", "http://localhost:*"]
}
```

Hostname matching is case-insensitive and treats `hooks.example.com.`, with the trailing dot that marks a fully qualified domain name, the same as `hooks.example.com`, which is how DNS treats them.

In the Agent SDK's `managedSettings` option, Claude Code ignores a list with entries, so pass it in the SDK's [`settings` option](/docs/en/agent-sdk/typescript#options) instead. See [what an empty list does in parent settings](/docs/en/claude-apps-gateway#how-hook-and-skill-keys-in-parent-settings-take-effect).

### `allowManagedHooksOnly`

Restrict hook execution to hooks your organization deploys.

* **Scope**: [`Managed`](#scopes)
* **Type**: Boolean
  * `true`: only managed hooks run, plus Agent SDK hooks and hooks from plugins your managed settings force-enable. See [What runs under `allowManagedHooksOnly`](#what-runs-under-allowmanagedhooksonly)
  * `false`: hooks from every settings scope and plugin run
* **Default**: unset, so hooks from every settings scope and plugin run

```json managed-settings.json theme={null}
{
  "allowManagedHooksOnly": true
}
```

#### What runs under `allowManagedHooksOnly`

When you set it to `true`, Claude Code changes which hooks and hook-like commands load:

* **Managed and SDK hooks run**: hooks from managed settings and hooks the [Agent SDK](/docs/en/agent-sdk/overview) registers in process
* **Force-enabled plugin hooks run**: hooks from plugins your managed settings force-enable through [`enabledPlugins`](#enabledplugins). Claude Code matches on the full `plugin@marketplace` ID, so a plugin with the same name from a different marketplace stays blocked. This lets you distribute vetted hooks through an organization marketplace while blocking everything else. A [mod](/docs/en/plugins/mods/overview) in such a plugin loads only when it [counts as your organization's](/docs/en/plugins/mods/admin#install-your-organizations-mods)
* **Monitors from other plugins are blocked**: a plugin's [monitors](/docs/en/plugins/components#monitors) don't start unless the plugin is force-enabled. Requires Claude Code v2.1.310 or later
* **Everything else is blocked**: user, project, and local hooks, hooks and mods from other installed plugins, and hooks declared in agent frontmatter. [Mods built into Claude Code](/docs/en/plugins/mods/overview#mods-built-into-claude-code) keep running. To block only users' mods, set [`allowManagedModsOnly`](/docs/en/plugins/mods/admin#set-options-on-the-built-in-guard) instead.
* **Command-sourced plugins are disabled**: in terminal sessions, Claude Code also disables plugins with a [`command` source](/docs/en/plugins/marketplace-reference#command-plugin-source), even ones your managed settings force-enable. To allow them, set [`disableCommandPluginSources`](#disablecommandpluginsources) to `false` explicitly
* **Marketplace `headersHelper` commands are blocked**: Claude Code also blocks marketplace [`headersHelper` commands](/docs/en/plugins/host-marketplace#authenticate-archive-downloads) unless [`disableCommandPluginSources`](#disablecommandpluginsources) is explicitly set to `false`, except for a marketplace that managed settings themselves declare. Requires Claude Code v2.1.238 or later
* **Status line and file suggestion narrow to managed settings**: Claude Code reads [`statusLine`](/docs/en/statusline) and [`fileSuggestion`](#filesuggestion) from managed settings only, following the [status line and file suggestion gates](#status-line-and-file-suggestion-gates)

The [`/goal`](/docs/en/goal) command can't run while this key is set, because it depends on hooks.

#### Make force-enabled plugin hooks harder to edit

If your managed settings force-enable a plugin, developers can edit its hooks when Claude Code runs it from [a copy in their `~/.claude/plugins` directory](/docs/en/plugins/loading#in-place-and-copied-plugins). Plugins from a remote marketplace run from that copy. To make a hook harder to edit, choose one of these setups:

* **Move the hook to the managed settings where you set `allowManagedHooksOnly`**: it's then as hard to edit as those settings, which a developer with admin rights on the machine [can still change](/docs/en/managed-settings#what-a-developer-can-change). If the hook runs a script, put the script on each machine in a directory that only an administrator can write to, parent directories included.
* **Keep the hook in a plugin**: on each machine, deploy the plugin's marketplace to a directory that only an administrator can write to, parent directories included. [Declare that directory](/docs/en/plugins/mods/admin#install-your-organizations-mods) by absolute path in the managed [`extraKnownMarketplaces`](#extraknownmarketplaces) setting, and list the plugin in the marketplace by relative path so that Claude Code runs it from there.

If you keep the hook in a plugin that needs [Node.js packages](/docs/en/plugins/loading#when-the-dependency-install-runs), install them yourself in the plugin's folder inside the marketplace directory. If you also restrict marketplaces with [`strictKnownMarketplaces`](#strictknownmarketplaces), add the marketplace directory to that list, or Claude Code refuses to register the marketplace.

### `disableAllHooks`

Turn off [hooks](/docs/en/hooks#disable-or-remove-hooks), any custom [status line](/docs/en/statusline), and any custom [file suggestion](#filesuggestion) command. Use it to turn all of these off temporarily without deleting them from your settings.

* **Scope**: [`Any file`](#scopes). Only managed settings can disable managed hooks.
* **Type**: Boolean
  * `true`: Claude Code turns off hooks, any custom status line, and any custom file suggestion command
  * `false`: hooks, the status line, and the file suggestion command run
* **Default**: unset, so hooks run

```json settings.json theme={null}
{
  "disableAllHooks": true
}
```

If several files set this key, the [highest-precedence](/docs/en/settings#settings-precedence) value applies. When that value is `true`, which hooks stop depends on where it's set:

* **In managed settings**: Claude Code disables every configured hook, including managed ones, and keeps running the hooks the [Agent SDK](/docs/en/agent-sdk/overview) registers in process
* **In the Agent SDK's `managedSettings` option**: on a machine where an administrator deploys managed settings, Claude Code ignores this key unless the administrator [lets an embedding host add policy](/docs/en/managed-settings#let-an-embedding-host-add-policy). Where the key takes effect, user, project, local, and plugin hooks stop, as do any in the SDK's `settings` option. An administrator's managed hooks, [force-enabled](#enabledplugins) plugins' hooks, and your [SDK hook callbacks](/docs/en/agent-sdk/hooks) keep running. Requires Claude Code v2.1.309 or later.
* **In any other settings file**: Claude Code disables project and local hooks, and in most cases user and plugin hooks. Managed hooks, Agent SDK hooks, and hooks from plugins force-enabled in managed [`enabledPlugins`](#enabledplugins) keep running.

The key also stops [mods](/docs/en/plugins/mods/overview), which are plugins whose code registers hooks:

* **In managed settings**: the mods in every installed plugin stop, your organization's included
* **In any other settings file**: the mods you installed stop, and [your organization's mods](/docs/en/plugins/mods/admin#install-your-organizations-mods) keep running

Mods built into Claude Code keep running in both cases. Each has [its own switch](/docs/en/plugins/mods/overview#mods-built-into-claude-code).

Keeping Agent SDK hooks running when managed settings set this key requires Claude Code v2.1.242 or later.

The [`/goal`](/docs/en/goal) command can't run while hooks are disabled, and the `/hooks` menu shows a notice instead of your hooks.

#### Status line and file suggestion gates

Claude Code makes two decisions for `statusLine` and `fileSuggestion`, in this order:

* **Off entirely**: when managed settings set `disableAllHooks`, or when the folder isn't trusted under the same [workspace trust rule as hooks in settings files](/docs/en/permissions#what-runs-before-you-trust-a-folder)
* **Narrowed to managed settings**: when [`allowManagedHooksOnly`](#allowmanagedhooksonly) is set, when `disableAllHooks` is `true` outside managed settings after [settings precedence](/docs/en/hooks#disable-or-remove-hooks) applies, or when you start Claude Code with `--safe-mode`

When `statusLine` or `fileSuggestion` is narrowed to managed settings, Claude Code skips your value without warning. If managed settings don't set that key, the status line is disabled or `@` autocomplete falls back to the built-in file suggestion.

### `disableWorkflows`

Turn off [dynamic workflows](/docs/en/workflows#turn-workflows-off) and the bundled workflow commands for everyone your settings reach, such as an organization through managed settings. To turn workflows on or off just for yourself, use [`enableWorkflows`](#enableworkflows) instead, which the **Dynamic workflows** toggle in `/config` writes to your user settings.

* **Scope**: [`Any file`](#scopes)
* **Type**: Boolean
  * `true`: Claude Code turns off dynamic workflows and the bundled workflow commands for everyone your settings reach
  * `false`: the same as unset; whether workflows are on then follows [`enableWorkflows`](#enableworkflows) and your plan's default
* **Default**: `false`
* **Per-session overrides**: [`CLAUDE_CODE_DISABLE_WORKFLOWS`](/docs/en/env-vars) turns workflows off for one session; whichever of the two turns them off, the other can't turn them back on

```json settings.json theme={null}
{
  "disableWorkflows": true
}
```

### `enableWorkflows`

Turn [dynamic workflows](/docs/en/workflows) on or off for yourself when your plan's default isn't what you want. Appears in `/config` as **Dynamic workflows**, which writes this key to your user settings and removes it again when you toggle back to your plan's default. To turn workflows off for everyone from managed settings, use [`disableWorkflows`](#disableworkflows) instead.

* **Scope**: [`Any file`](#scopes)
* **Type**: Boolean
  * `true`: Claude Code turns dynamic workflows on for you
  * `false`: Claude Code turns dynamic workflows off for you
* **Default**: unset, so workflows are on unless you're on the Pro plan, where they're off
* **Per-session overrides**: [`CLAUDE_CODE_DISABLE_WORKFLOWS`](/docs/en/env-vars) turns workflows off for one session, and `true` here can't turn them back on while it's set

```json settings.json theme={null}
{
  "enableWorkflows": true
}
```

[`disableWorkflows`](#disableworkflows) and your organization's workflows policy also take precedence: `enableWorkflows: true` can't turn workflows back on while any source turns workflows off. Claude Code hides the `/config` row while a source other than your user settings sets `enableWorkflows`, or sets `disableWorkflows` to `true`.

### `hooks`

Run your own commands, prompts, agents, HTTP requests, or MCP tools as [hooks](/docs/en/hooks) at points in Claude Code's lifecycle, such as before a tool call or when a session starts.

* **Scope**: [`Any file`](#scopes). Hooks merge across user, project, local, and managed settings. If you deploy more than one managed source, see [how Claude Code combines them](/docs/en/managed-settings#how-claude-code-combines-managed-sources).
* **Type**: object keyed by [hook event](/docs/en/hooks#hook-events); each value is an array of `{ "matcher", "hooks" }` groups whose `hooks` entries have a `type` of `"command"`, `"prompt"`, `"agent"`, `"http"`, or `"mcp_tool"`
* **Default**: unset, so no hooks run

This example runs a script before every Bash tool call:

```json settings.json theme={null}
{
  "hooks": {
    "PreToolUse": [
      {
        "matcher": "Bash",
        "hooks": [
          { "type": "command", "command": "~/.claude/hooks/check-bash.sh" }
        ]
      }
    ]
  }
}
```

For events, matcher patterns, and handler fields, see the [hooks reference](/docs/en/hooks#configuration).

### `httpHookAllowedEnvVars`

An [HTTP hook](/docs/en/hooks#http-hook-fields) can put the value of an environment variable into a request header, for example an `Authorization: Bearer $HOOK_TOKEN` header, but only for variables the hook lists in its own `allowedEnvVars`.

Set this key in managed settings to cover hooks your organization deploys, or in any settings file to cover other hooks. A covered hook can use a variable only if both its own `allowedEnvVars` and this key's list, merged across settings files, name it.

* **Scope**: [`Any file`](#scopes). Arrays merge across settings files.
* **Type**: array of environment variable names
* **Default**: unset, so each hook's own `allowedEnvVars` list applies

This example limits header interpolation to `MY_TOKEN` and `HOOK_SECRET`:

```json settings.json theme={null}
{
  "httpHookAllowedEnvVars": ["MY_TOKEN", "HOOK_SECRET"]
}
```

In the Agent SDK's `managedSettings` option, Claude Code ignores a list with entries, so pass it in the SDK's [`settings` option](/docs/en/agent-sdk/typescript#options) instead. See [what an empty list does in parent settings](/docs/en/claude-apps-gateway#how-hook-and-skill-keys-in-parent-settings-take-effect).

### `workflowKeywordTriggerEnabled`

Choose whether typing the keyword `ultracode` in a prompt triggers a [dynamic workflow](/docs/en/workflows#ask-for-a-workflow-in-your-prompt). Set it to `false` to type the word without triggering one.

* **Scope**: [`Any file`](#scopes). Appears in `/config` as **Ultracode keyword trigger**.
* **Type**: Boolean
  * `true`: typing `ultracode` in a prompt triggers a dynamic workflow
  * `false`: you can type the word without triggering one
* **Default**: `true`

```json settings.json theme={null}
{
  "workflowKeywordTriggerEnabled": false
}
```

The `ultracode` effort setting, `/workflows`, and saved workflow commands are unaffected.

### `workflowSizeGuideline`

Set the [agent count Claude aims for](/docs/en/workflows#set-a-size-guideline) in the dynamic workflows it writes. Claude Code sends the value to Claude as advice, not an enforced cap: `"small"` asks for fewer than 5 agents, `"medium"` fewer than 10, and `"large"` fewer than 50. Choose `"small"` when you want to bound what a workflow spends.

* **Scope**: [`Any file`](#scopes). A value there takes precedence over the **Dynamic workflow size** choice in `/config`, which Claude Code stores in `~/.claude.json`, and Claude Code hides that row while a settings file sets the key.
* **Type**: string, one of:
  * `"unrestricted"`: no guideline, so Claude sizes the workflow to the task
  * `"small"`: Claude aims for fewer than 5 agents
  * `"medium"`: Claude aims for fewer than 10 agents
  * `"large"`: Claude aims for fewer than 50 agents
* **Default**: `"medium"`, or `"small"` when you're signed in on a Pro plan with Claude Code v2.1.271 or later

```json settings.json theme={null}
{
  "workflowSizeGuideline": "small"
}
```

## Plugins and skills

Enable plugins, register marketplaces, restrict which plugin sources an organization allows, and control which skills load. For installing and building plugins, see [Plugins](/docs/en/plugins/overview).

### `disableBundledSkills`

Turn off [bundled skills](/docs/en/skills#bundled-skills) and [bundled workflows](/docs/en/workflows#bundled-workflows). Built-in commands such as `/init` stay typable but are hidden from the model.

* **Scope**: [`Any file`](#scopes)
* **Type**: Boolean
  * `true`: Claude Code removes bundled skills and workflows and hides built-in commands such as `/init` from the model
  * `false`: bundled skills load
* **Default**: unset, so bundled skills load
* **Per-session overrides**: [`CLAUDE_CODE_DISABLE_BUNDLED_SKILLS`](/docs/en/env-vars) set to `1` turns bundled skills off for one session; whichever of the two turns them off, the other can't turn them back on

```json settings.json theme={null}
{
  "disableBundledSkills": true
}
```

Skills from installed plugins, `.claude/skills/`, and `.claude/commands/` are unaffected. `/doctor` stays typable like the built-in commands; to hide it, set [`DISABLE_DOCTOR_COMMAND`](/docs/en/env-vars) instead.

### `disableSkillShellExecution`

Turn off inline shell execution for `` !`...` `` and ` ```! ` blocks in [skills](/docs/en/skills) and custom commands from user, project, plugin, synced, or additional-directory sources. Claude Code replaces each command with `[shell command execution disabled by policy]` instead of running it.

* **Scope**: [`Any file`](#scopes). A `true` in managed settings can't be overridden by `false` elsewhere.
* **Type**: Boolean
  * `true`: Claude Code replaces each inline shell command with `[shell command execution disabled by policy]` instead of running it
  * `false`: inline shell can run
* **Default**: unset, so inline shell can run

```json settings.json theme={null}
{
  "disableSkillShellExecution": true
}
```

Bundled skills and skills deployed through managed settings are unaffected.

### `skillOverrides`

Hide or collapse a [skill](/docs/en/skills#override-skill-visibility-from-settings) without editing its `SKILL.md`. Claude Code applies the value under each skill's name to the skill list Claude sees and to your `/` autocomplete.

* **Scope**: [`Any file`](#scopes). The `/skills` menu writes to `.claude/settings.local.json`.
* **Type**: object mapping skill name to one of:
  * `"on"`: Claude sees the skill and you can type `/name`
  * `"name-only"`: Claude sees the skill by name without its description
  * `"user-invocable-only"`: Claude doesn't see the skill, but you can still type `/name`
  * `"off"`: Claude doesn't see the skill and `/name` is hidden from autocomplete
* **Default**: unset, so every skill is `"on"`

This example lists `legacy-context` to Claude by name only and hides `deploy` from Claude and from `/` autocomplete:

```json settings.json theme={null}
{
  "skillOverrides": {
    "legacy-context": "name-only",
    "deploy": "off"
  }
}
```

Overrides don't apply to skills from plugins installed from a marketplace, which you manage through `/plugin`.

In managed settings and files passed with `--settings`, a key on a bundled skill's alias, such as `checkup` for `/doctor`, also applies to the skill; see [how alias keys combine with keys on the skill's own name](/docs/en/skills#override-skill-visibility-from-settings).

### `syncClaudeAiSkills`

Turn off the download of the [skills enabled for your claude.ai account](/docs/en/skills#how-synced-skills-behave) in [terminal sessions where you sign in with that account](/docs/en/skills#where-synced-skills-load).

* **Scope**: [`User, local, or managed`](#scopes), and files passed with `--settings`.
* **Type**: Boolean
  * `false`: Claude Code stops downloading synced skills and can move the ones already downloaded to a [`.trash/` folder](/docs/en/claude-directory#cleaned-up-automatically)
  * `true`: the same as unset
* **Default**: unset, so sessions signed in with your claude.ai account sync your skills

This example stops terminal sessions from downloading the account's skills:

```json settings.json theme={null}
{
  "syncClaudeAiSkills": false
}
```

### `syncClaudeAiPlugins`

Turn off the download of the [plugins enabled for your claude.ai account](/docs/en/plugins/loading#synced-plugins) in terminal sessions where you sign in with that account. Claude Code downloads them into `~/.claude/plugins/synced/` and loads each one as `<name>@synced`. Requires Claude Code v2.1.273 or later.

* **Scope**: [`User, local, or managed`](#scopes), and files passed with `--settings`.
* **Type**: Boolean
  * `false`: Claude Code stops downloading synced plugins and stops loading the ones already in `~/.claude/plugins/synced/`. In user or managed settings, it also moves them to `~/.claude/plugins/.trash/`
  * `true`: the same as unset
* **Default**: unset, so sessions signed in with your claude.ai account sync your plugins

To turn off one synced plugin that your organization doesn't require, set `"<name>@synced": false` in [`enabledPlugins`](#enabledplugins).

This example stops terminal sessions from downloading the account's plugins:

```json settings.json theme={null}
{
  "syncClaudeAiPlugins": false
}
```

### `allowedChannelPlugins`

Choose which [channel](/docs/en/channels) plugins can push messages into sessions in your organization. When you set it, Claude Code uses your list in place of the default Anthropic allowlist; each entry names a plugin and the marketplace it comes from.

* **Scope**: [`Managed`](#scopes)
* **Type**: array of objects, each with `marketplace` and `plugin` strings. An entry can instead be a `"plugin@marketplace"` string such as `"telegram@claude-plugins-official"`, which Claude Code treats as the equivalent object. The string form requires Claude Code v2.1.267 or later; earlier versions reject the whole `allowedChannelPlugins` value when it contains one
* **Default**: unset, so Claude Code uses the default Anthropic allowlist

This example turns channels on and allows only the Telegram plugin from the official Anthropic marketplace:

```json managed-settings.json theme={null}
{
  "channelsEnabled": true,
  "allowedChannelPlugins": [
    { "marketplace": "claude-plugins-official", "plugin": "telegram" }
  ]
}
```

An empty array blocks every channel plugin unless a user loads it with [`--dangerously-load-development-channels`](/docs/en/channels#restrict-which-channel-plugins-can-run).

This key takes effect once channels pass the [`channelsEnabled`](#channelsenabled) gate for the account: on Team and Enterprise plans, and on Console accounts with managed settings, that means `channelsEnabled: true`. See [Restrict which channel plugins can run](/docs/en/channels#restrict-which-channel-plugins-can-run).

### `blockedMarketplaces`

Block plugin marketplace sources for your organization. Claude Code checks the blocklist on marketplace add and on plugin install, update, refresh, and auto-update.

If you set this key in the [claude.ai admin console](/docs/en/server-managed-settings), claude.ai also applies it when anyone in your organization adds a marketplace from a git repository on claude.ai, as [How restrictions work](/docs/en/plugins/org#restrict-what-users-can-install) describes.

* **Scope**: [`Managed`](#scopes)
* **Type**: array of marketplace source objects, in the same forms as [`strictKnownMarketplaces`](#allowed-source-types)
* **Default**: unset, so no marketplace is blocked

This example blocks one GitHub repository as a marketplace source:

```json managed-settings.json theme={null}
{
  "blockedMarketplaces": [
    { "source": "github", "repo": "untrusted/plugins" }
  ]
}
```

To block every marketplace repository under one GitHub owner, use the [owner-wildcard form](#owner-wildcards) `"owner/*"` in a `github` entry. Requires Claude Code v2.1.223 or later.

To block [`@skills-dir` plugins](/docs/en/plugins/loading#plugins-shared-through-a-repository), add a `{ "source": "skills-dir" }` entry. These plugins load from `~/.claude/skills/` or a project's `.claude/skills/` directory.

### `channelsEnabled`

Allow [channels](/docs/en/channels) for your organization. On claude.ai Team and Enterprise plans, Claude Code blocks channels until you set this to `true`. For [Anthropic Console](/docs/en/authentication#claude-console-authentication) accounts that authenticate with an API key, channels are allowed by default. If your organization deploys managed settings, Claude Code blocks channels on those accounts too until you set this key to `true`.

* **Scope**: [`Managed`](#scopes)
* **Type**: Boolean
  * `true`: Claude Code allows channels for your organization
  * `false`: the same as unset; whether channels are blocked depends on your plan, as the Default says
* **Default**: unset; channels are blocked on Team and Enterprise plans and on Console accounts with managed settings, and allowed on Pro, Max, and Ultra plans and on Console accounts without managed settings

```json managed-settings.json theme={null}
{
  "channelsEnabled": true
}
```

To restrict which plugins can register as channels once they're enabled, set [`allowedChannelPlugins`](#allowedchannelplugins). See [Enterprise controls](/docs/en/channels#enterprise-controls).

### `disableCommandPluginSources`

Block the [`command` plugin source](/docs/en/plugins/marketplace-reference#command-plugin-source), which installs a plugin by running a marketplace-declared command on the user's machine. Requires Claude Code v2.1.229 or later.

When this key blocks command sources, it also blocks a marketplace's [`headersHelper` command](/docs/en/plugins/host-marketplace#authenticate-archive-downloads), unless managed settings declare that marketplace. Blocking the `headersHelper` command requires Claude Code v2.1.238 or later.

* **Scope**: [`Managed`](#scopes)
* **Type**: Boolean
  * `true`: Claude Code doesn't run the marketplace-declared command, doesn't install or update command-sourced plugins, and stops loading installed ones in terminal sessions
  * `false`: Claude Code allows command-sourced plugins explicitly
* **Default**: unset, so Claude Code follows [`allowManagedHooksOnly`](#allowmanagedhooksonly): an organization that restricts hook execution to managed settings gets command sources disabled too. An application that passes [`disableAllHooks: true`](#disableallhooks) in the Agent SDK's `managedSettings` option doesn't by itself disable command sources.

```json managed-settings.json theme={null}
{
  "disableCommandPluginSources": true
}
```

### `pluginSuggestionMarketplaces`

Name the marketplaces whose plugins can appear as contextual install suggestions, in spinner tips and pinned at the top of the `/plugin` **Discover** tab. Suggestions come from each plugin's `relevance` declaration in its marketplace entry. Built-in tips for Anthropic's plugins can appear with any value of this key.

* **Scope**: [`Managed`](#scopes)
* **Type**: array of marketplace names
* **Default**: unset, so no marketplace-declared suggestions surface

```json managed-settings.json theme={null}
{
  "pluginSuggestionMarketplaces": ["acme-corp-plugins"]
}
```

A name in the list takes effect only when both of these are true:

* The marketplace is registered on the machine.
* The same managed settings declare the source it's registered from, in the [`extraKnownMarketplaces`](#extraknownmarketplaces) entry for that name or in [`strictKnownMarketplaces`](#strictknownmarketplaces). For the official marketplace, you can skip the declaration.

See [Suggest plugins by context](/docs/en/plugins/relevance).

### `pluginTrustMessage`

Add your organization's own text to the plugin trust warning in the `/plugin` details pane, for example to confirm that plugins from your internal marketplace are vetted. On v2.1.339 or later, users who [type `/plugin install`](/docs/en/plugins/install#install-a-plugin) with `name@marketplace` or a [git address](/docs/en/plugins/install#install-from-a-git-address) see your text after the install succeeds.

* **Scope**: [`Managed`](#scopes)
* **Type**: string
* **Default**: unset, so Claude Code shows the standard warning alone

```json managed-settings.json theme={null}
{
  "pluginTrustMessage": "All plugins from our marketplace are approved by IT"
}
```

### `strictKnownMarketplaces`

Restrict which plugin marketplace sources users in your organization can add and install plugins from. Claude Code enforces the allowlist on marketplace add and on plugin install, update, refresh, and auto-update.

If you set this key in the [claude.ai admin console](/docs/en/server-managed-settings), claude.ai also applies it when anyone in your organization adds a marketplace from a git repository on claude.ai, as [How restrictions work](/docs/en/plugins/org#restrict-what-users-can-install) describes.

* **Scope**: [`Managed`](#scopes)
* **Type**: array of marketplace source objects; see [Allowed source types](#allowed-source-types)
* **Default**: unset, so users can add any marketplace. An empty array is a complete lockdown that blocks every marketplace source, including the official Anthropic marketplace

This example allows two GitHub repositories, one pinned to the `v2.0` ref, and one hosted `marketplace.json` URL:

```json managed-settings.json theme={null}
{
  "strictKnownMarketplaces": [
    { "source": "github", "repo": "acme-corp/approved-plugins" },
    { "source": "github", "repo": "acme-corp/security-tools", "ref": "v2.0" },
    { "source": "url", "url": "https://plugins.example.com/marketplace.json" }
  ]
}
```

You can also write this key as `allowedMarketplaces`; [Marketplace key aliases](#marketplace-key-aliases) describes how Claude Code treats the alias and which version accepts it. This key is a policy gate: it controls what users may add but registers nothing. To restrict and pre-register in one file, see [Combine with `extraKnownMarketplaces`](#combine-with-extraknownmarketplaces). For the user-facing view, see [Managed marketplace restrictions](/docs/en/plugins/org#restrict-what-users-can-install).

#### Allowed source types

Each entry below shows one allowlist entry per source type and the fields it accepts. Most types match exactly; `hostPattern` and `pathPattern` match by regex, and `github` entries can use an [owner wildcard](#owner-wildcards).

| Source | Example entry | Fields |
| :- | :- | :- |
| `github` | `{ "source": "github", "repo": "acme-corp/plugins", "ref": "main", "path": ".claude-plugin/marketplace.json" }` | `repo` required; `ref` is a branch, tag, or commit SHA; `path` is the [marketplace file's path](/docs/en/plugins/marketplace-reference#fields-by-type) in the repository |
| `git` | `{ "source": "git", "url": "https://gitlab.example.com/tools/plugins.git", "ref": "production" }` | `url` required; `ref` and `path` as for `github` |
| `url` | `{ "source": "url", "url": "https://plugins.example.com/marketplace.json" }` | `url` required. For authenticated access, set the `headers` field in the marketplace's `source` object under [`extraKnownMarketplaces`](#extraknownmarketplaces) |
| `file` | `{ "source": "file", "path": "/opt/acme-corp/plugins/marketplace.json" }` | `path` required, the absolute path to a `marketplace.json` file |
| `directory` | `{ "source": "directory", "path": "/opt/acme-corp/approved-marketplaces" }` | `path` required, the absolute path to a directory containing `.claude-plugin/marketplace.json` |
| `hostPattern` | `{ "source": "hostPattern", "hostPattern": "^github\\.example\\.com$" }` | `hostPattern` required, a regex matched anywhere in the marketplace host; anchor it with `^` and `$` to match the whole host |
| `pathPattern` | `{ "source": "pathPattern", "pathPattern": "^/opt/approved/" }` | `pathPattern` required, a regex matched anywhere in the `path` of `file` and `directory` sources; start it with `^` to pin a prefix |
| `skills-dir` | `{ "source": "skills-dir" }` | No fields |

Some source types carry rules beyond the table:

* **`url`**: a URL marketplace downloads only the `marketplace.json` file, and Claude Code doesn't fetch plugin files by relative path from that server, so its plugins must use a [plugin source](/docs/en/plugins/marketplace-reference#plugin-sources) other than a relative path, such as an archive URL, which can be on the same host. For plugins with relative paths, use a Git-based marketplace instead. See [Plugins with relative paths fail in URL-based marketplaces](/docs/en/plugins/troubleshooting#plugins-with-relative-paths-fail-in-url-based-marketplaces).
* **`hostPattern`**: use it to allow every marketplace on an internal GitHub Enterprise or GitLab server without listing each repository. Claude Code matches `github` sources against `github.com`, takes the hostname from `url` sources, and takes it from `git` sources depending on the [git URL](https://git-scm.com/docs/git-clone#_git_urls)'s form:

  * A URL with a scheme, such as `https://` or `ssh://`: the hostname in the URL.
  * An SSH address without a scheme, in git's `user@host:path` form, such as `git@git.example.com:tools/plugins.git`: the host between `@` and `:`, which is the host git connects to.
  * Any other form without a scheme: no host, so no `strictKnownMarketplaces` `hostPattern` entry matches it. For a `blockedMarketplaces` `hostPattern`, Claude Code takes a host from a wider set of forms, so a blocklist entry can still match such a form. Before v2.1.234, a `strictKnownMarketplaces` `hostPattern` also matched some forms that git doesn't treat as SSH addresses.

  `file` and `directory` sources have no host and never match a `hostPattern` entry.
* **`pathPattern`**: use it to allow filesystem marketplaces alongside `hostPattern` entries for network sources. A pattern such as `"^/opt/approved/"` matches paths that start with `/opt/approved/`.
* **`skills-dir`**: any allowlist, even an empty one, stops Claude Code loading [`@skills-dir` plugins](/docs/en/plugins/loading#plugins-shared-through-a-repository) from both `~/.claude/skills/` and a project's `.claude/skills/`. To keep loading them, add the `{ "source": "skills-dir" }` entry and leave [`strictPluginOnlyCustomization`](#strictpluginonlycustomization) unset. The entry has no meaning outside this key and `blockedMarketplaces`.

#### Owner wildcards

A `github` entry whose `repo` value is `"<owner>/*"` matches every repository under that GitHub owner.

Owner wildcards work only in `strictKnownMarketplaces` and `blockedMarketplaces`, on Claude Code v2.1.223 or later.

This entry allows any marketplace repository in the `acme-corp` organization:

```json managed-settings.json theme={null}
{
  "strictKnownMarketplaces": [
    { "source": "github", "repo": "acme-corp/*" }
  ]
}
```

Only the whole repository-name position can be a wildcard. Claude Code ignores entries such as `*`, `*/plugins`, or `acme-corp/tools-*` as invalid, so they match no repository.

The matching rules differ between the two settings:

| Rule | `strictKnownMarketplaces` | `blockedMarketplaces` |
| - | - | - |
| Matching source spellings | `owner/repo` form only. A git URL that clones the same repository doesn't match | Any spelling, including git URLs that resolve to the same github.com repository |
| Owner case | Case-sensitive | Case-insensitive |
| `ref` | Follows the exact-entry rules: an entry with a `ref` matches only sources with that exact ref, and an entry without one matches only sources that don't specify a ref | An entry without a `ref` blocks all refs of the repositories it matches |
| `path` | Looser than the exact-entry rules: an entry with a `path` requires that exact value, while an entry without one matches any path inside the repository | An entry without a `path` blocks all paths of the repositories it matches |

#### Exact matching

For every source type except owner-wildcard `github` entries and the regex-matched `hostPattern` and `pathPattern` entries, Claude Code allows a user's addition only when the marketplace source matches an entry exactly. For the git-based sources `github` and `git`, exact matching includes the optional fields:

* The `repo` or `url` must match exactly
* The `ref` field must match exactly, or both must be undefined
* The `path` field must match exactly, or both must be undefined

For example, Claude Code treats each pair below as two different sources:

* `{ "source": "github", "repo": "acme-corp/plugins" }` and `{ "source": "github", "repo": "acme-corp/plugins", "ref": "main" }`
* `{ "source": "github", "repo": "acme-corp/plugins", "path": ".claude-plugin/marketplace.json" }` and `{ "source": "github", "repo": "acme-corp/plugins" }`

#### Allow only the official marketplace

To allow the official Anthropic marketplace and nothing else, list its repository:

```json managed-settings.json theme={null}
{
  "strictKnownMarketplaces": [
    { "source": "github", "repo": "anthropics/claude-plugins-official" }
  ]
}
```

With this entry, Claude Code keeps an already-registered official marketplace available and, on a fresh machine, registers the marketplace automatically the first time you start an interactive terminal session. Automatic registration most commonly misses:

* Non-interactive environments that run before the machine's first interactive terminal session.
* Machines where Claude Code has only run through the VS Code extension.
* Machines where Claude Code already ran an interactive terminal session under a policy that blocked the marketplace, such as the empty-array lockdown. Claude Code records the blocked attempt and doesn't retry after the policy changes.

On these machines, add the marketplace to [`extraKnownMarketplaces`](#extraknownmarketplaces) in the same `managed-settings.json` so Claude Code registers it automatically, or run `claude plugin marketplace add anthropics/claude-plugins-official`.

#### Combine with `extraKnownMarketplaces`

The two keys do different jobs. This table compares them:

| Aspect | `strictKnownMarketplaces` | `extraKnownMarketplaces` |
| - | - | - |
| Purpose | Organizational policy enforcement | Team convenience |
| Settings file | Managed settings only | Any settings file |
| Behavior | Blocks non-allowlisted additions | Registers missing marketplaces |
| When enforced | Before network and filesystem operations | Immediately from user or managed settings; after the workspace trust dialog for a repository's files |
| Can be overridden | No, highest precedence | Yes, by higher-precedence settings |
| Source format | Direct source object | Named marketplace with a nested `source` object |

To both restrict and pre-register a marketplace for all users, set both in `managed-settings.json`:

```json managed-settings.json theme={null}
{
  "strictKnownMarketplaces": [
    { "source": "github", "repo": "acme-corp/plugins" }
  ],
  "extraKnownMarketplaces": {
    "acme-tools": {
      "source": { "source": "github", "repo": "acme-corp/plugins" }
    }
  }
}
```

With only `strictKnownMarketplaces` set, users can still add an allowed marketplace themselves with `/plugin marketplace add`. The official Anthropic marketplace is the only one Claude Code registers automatically, and only when the allowlist allows it. [Allow only the official marketplace](#allow-only-the-official-marketplace) lists the machines it misses.

### `strictPluginOnlyCustomization`

Block skills, agents, hooks, and MCP servers from user and project sources. Combine it with [`strictKnownMarketplaces`](#strictknownmarketplaces) to choose which marketplaces users can install plugins from. Add [`disableSideloadFlags`](#disablesideloadflags) to reject the CLI flags that sideload plugins, agents, and MCP servers for a single run.

* **Scope**: [`Managed`](#scopes)
* **Type**: `true` to lock all of them, or an array naming the ones to lock, from `"skills"`, `"agents"`, `"hooks"`, and `"mcp"`
* **Default**: unset, so nothing is locked

This example locks skills and hooks and leaves agents and MCP servers unlocked:

```json managed-settings.json theme={null}
{
  "strictPluginOnlyCustomization": ["skills", "hooks"]
}
```

If you lock any surface, Claude Code also stops loading [skills-directory plugins](/docs/en/plugins/loading#skills-directory-plugins-blocked-by-managed-settings), the plugin folders that users keep under `~/.claude/skills/` or `.claude/skills/`.

The four sub-key entries below list what else each surface blocks and what still loads. Claude Code ignores surface names it doesn't recognize rather than failing the settings file, so you can add new surface names before every client has updated.

### `strictPluginOnlyCustomization.skills`

Lock the `skills` surface. Claude Code stops loading skills from `~/.claude/skills/` and `.claude/skills/`, custom commands from `~/.claude/commands/` and `.claude/commands/`, and skills and commands under `--add-dir` directories. It keeps loading bundled skills, skills in the managed policy directory, and skills from plugins other than [skills-directory plugins](/docs/en/plugins/loading#skills-directory-plugins-blocked-by-managed-settings).

The lock also blocks [skills from MCP servers](/docs/en/mcp#use-skills-from-mcp-servers) that users, projects, and `--mcp-config` add. Skills from claude.ai connectors still load.

* **Scope**: [`Managed`](#scopes)
* **Type**: the string `"skills"` in the [`strictPluginOnlyCustomization`](#strictpluginonlycustomization) array
* **Default**: not locked

```json managed-settings.json theme={null}
{
  "strictPluginOnlyCustomization": ["skills"]
}
```

### `strictPluginOnlyCustomization.agents`

Lock the `agents` surface. Claude Code stops loading agents from `~/.claude/agents/`, `.claude/agents/`, and `--add-dir` directories. It keeps loading built-in agents, agents in the managed policy directory, and agents from plugins other than [skills-directory plugins](/docs/en/plugins/loading#skills-directory-plugins-blocked-by-managed-settings).

* **Scope**: [`Managed`](#scopes)
* **Type**: the string `"agents"` in the [`strictPluginOnlyCustomization`](#strictpluginonlycustomization) array
* **Default**: not locked

```json managed-settings.json theme={null}
{
  "strictPluginOnlyCustomization": ["agents"]
}
```

### `strictPluginOnlyCustomization.hooks`

Lock the `hooks` surface:

* **Stops running**:
  * Hooks from user, project, and local `settings.json`
  * Frontmatter hooks in personal and project skills, custom commands, and agents, and in those under `--add-dir` directories
* **Keeps running**: hooks in managed settings, and hooks from plugins other than [skills-directory plugins](/docs/en/plugins/loading#skills-directory-plugins-blocked-by-managed-settings)

Skills, custom commands, and agents whose frontmatter hooks stop running still load while their own surface isn't locked.

A personal or project [skill](/docs/en/skills#where-skills-live) that declares `hooks` in its frontmatter also loses its [`allowed-tools`](/docs/en/skills#pre-approve-tools-for-a-skill) pre-approval, so your users get permission prompts for the tools that field lists. When such a skill runs in a subagent through [`context: fork`](/docs/en/skills#run-skills-in-a-subagent), it keeps the pre-approval. A skill that declares no `hooks` keeps its pre-approval too.

* **Scope**: [`Managed`](#scopes)
* **Type**: the string `"hooks"` in the [`strictPluginOnlyCustomization`](#strictpluginonlycustomization) array
* **Default**: not locked

```json managed-settings.json theme={null}
{
  "strictPluginOnlyCustomization": ["hooks"]
}
```

### `strictPluginOnlyCustomization.mcp`

Lock the `mcp` surface. Claude Code stops loading MCP servers from `~/.claude.json` and `.mcp.json`. It keeps loading these servers:

* Servers from [`managedMcpServers`](#managedmcpservers)
* claude.ai connectors
* `--mcp-config` servers
* Servers from plugins other than [skills-directory plugins](/docs/en/plugins/loading#skills-directory-plugins-blocked-by-managed-settings)

If you also deploy `managed-mcp.json`, its [exclusive control](/docs/en/managed-mcp#exclusive-control-with-managed-mcp-json) decides which servers load.

* **Scope**: [`Managed`](#scopes)
* **Type**: the string `"mcp"` in the [`strictPluginOnlyCustomization`](#strictpluginonlycustomization) array
* **Default**: not locked

```json managed-settings.json theme={null}
{
  "strictPluginOnlyCustomization": ["mcp"]
}
```

### `enabledPlugins`

Turn individual [plugins](/docs/en/plugins/overview) on or off, keyed by `plugin-name@marketplace-name`.

A marketplace plugin with no entry at any scope stays off, and when you install one, Claude Code writes its entry from [`defaultEnabled`](/docs/en/plugins/manifest-reference#defaultenabled). For a plugin loaded another way, such as with `--plugin-dir`, see [how each plugin origin turns on or off](/docs/en/plugins/loading#find-where-a-plugin-came-from). When you enable or disable a plugin with `/plugin` or `claude plugin enable`, Claude Code writes this key for you.

* **Scope**: [`Any file`](#scopes)
* **Type**: object mapping `plugin-name@marketplace-name` to a Boolean
* **Default**: unset

This example enables two plugins from the `team-tools` marketplace and disables one from `personal`:

```json settings.json theme={null}
{
  "enabledPlugins": {
    "code-formatter@team-tools": true,
    "deployment-tools@team-tools": true,
    "experimental-features@personal": false
  }
}
```

Each scope serves a different purpose:

* **User settings**: your personal plugin preferences
* **Project settings**: plugins turned on for everyone in the repository. This doesn't install them, so each user [installs them](/docs/en/plugins/org#require-plugins-per-repository).
* **Local settings**: per-machine overrides, gitignored when Claude Code saves a setting there
* **Managed settings**: organization-wide policy. A plugin set to `false` here is blocked from installation at every scope and hidden from the marketplace

To opt out of a plugin, check which settings enable it:

* **Project settings**: set the plugin to `false` in `.claude/settings.local.json`. Project settings take precedence over a `false` in user settings.
* **Managed settings**: the plugin stays on, because managed settings override local settings.

### `extraKnownMarketplaces`

Register additional plugin marketplaces by name, so that people who open the repository, or everyone your managed settings reach, get the marketplace without adding it themselves. Claude Code registers each marketplace it doesn't already know. Whether a plugin that [`enabledPlugins`](#enabledplugins) names from it installs depends on the plugin's source and which file enables it; [Enabled in project settings but not installed](/docs/en/plugins/loading#enabled-in-project-settings-but-not-installed) has the rules.

* **Scope**: [`Any file`](#scopes). Claude Code honors entries in a repository's `.claude/settings.json` or `.claude/settings.local.json` only after you accept the workspace trust dialog for that folder; in a folder you haven't trusted, including a `-p` run there, it ignores them without a message.
* **Type**: object mapping a marketplace name to an object with a `source` object and an optional `autoUpdate` Boolean
* **Default**: unset

This example registers a GitHub marketplace and a marketplace from a self-hosted git URL:

```json settings.json theme={null}
{
  "extraKnownMarketplaces": {
    "acme-tools": {
      "source": {
        "source": "github",
        "repo": "acme-corp/claude-plugins"
      }
    },
    "security-plugins": {
      "source": {
        "source": "git",
        "url": "https://git.example.com/security/plugins.git"
      }
    }
  }
}
```

[What runs before you trust a folder](/docs/en/permissions#what-runs-before-you-trust-a-folder) compares the trust gate with the other content a repository can supply. You can also write this key as `additionalMarketplaces`; see [Marketplace key aliases](#marketplace-key-aliases).

Set `"autoUpdate": true` alongside `source` to include that marketplace and its installed plugins in [background auto-update](/docs/en/plugins/loading#when-auto-update-runs). When omitted, `claude-plugins-official` and most other official Anthropic marketplaces default to `true`, and third-party marketplaces default to `false`. See [Configure auto-updates](/docs/en/plugins/install#keep-plugins-updated).

When more than one settings file defines a marketplace entry under the same name, Claude Code uses the entry from the [highest-precedence file](/docs/en/settings#settings-precedence) whole. That entry replaces the lower-precedence entry and inherits none of its fields, so a redefinition can't combine one file's `source.headers` credential with a URL another file controls. Before v2.1.228, Claude Code merged same-name entries field by field, so an entry in a higher-precedence file could inherit fields it didn't set, including another file's `headers`.

#### Marketplace source types

The `source` object in an `extraKnownMarketplaces` entry takes one of these forms:

* **`github`**: a GitHub repository, with `repo`
* **`git`**: a git repository, with `url`
* **`url`**: a direct URL to a `marketplace.json` file, with `url` and optional `headers` and `headersHelper` for [authenticated access](/docs/en/plugins/host-marketplace#authenticate-archive-downloads). `headersHelper` names a command that prints headers whose values are too short-lived to list in `headers`, and requires Claude Code v2.1.238 or later
* **`file`**: a local path to a `marketplace.json` file, with `path`
* **`directory`**: a local filesystem path, with `path`. Use it for development, or for a marketplace your organization [deploys to each machine](/docs/en/plugins/mods/admin#install-your-organizations-mods).
* **`settings`**: an [inline marketplace](#declare-a-marketplace-inline) in the settings file, with `name` and `plugins`

The `git` source type works with any git hosting service, including self-hosted GitLab and Bitbucket. See [Private repositories](/docs/en/plugins/host-marketplace#grant-access-to-a-private-marketplace) for setup details and [Fields by type](/docs/en/plugins/marketplace-reference#fields-by-type) for more `source` fields.

#### Declare a marketplace inline

To declare a marketplace without a hosted repository, use a `settings` source whose `name` matches the marketplace key. Its plugins must reference external sources such as GitHub or npm. You still enable each plugin separately in `enabledPlugins`.

This example declares one plugin inline:

```json settings.json theme={null}
{
  "extraKnownMarketplaces": {
    "team-tools": {
      "source": {
        "source": "settings",
        "name": "team-tools",
        "plugins": [
          {
            "name": "code-formatter",
            "source": {
              "source": "github",
              "repo": "acme-corp/code-formatter"
            }
          }
        ]
      }
    }
  }
}
```

If an inline plugin has an [`archive` source](/docs/en/plugins/marketplace-reference#archive-plugin-source), you can [authenticate its download](/docs/en/plugins/host-marketplace#authenticate-archive-downloads). On the plugin's entry, set `headers` for fixed values, or `headersHelper` for a command that prints short-lived ones. Both fields require Claude Code v2.1.238 or later.

If the plugin's entry is in project, local, or `--add-dir` settings, Claude Code removes request-routing and client-identity headers, such as `Host`, from the ones you set. See also [when Claude Code skips the command](/docs/en/plugins/host-marketplace#when-claude-code-skips-a-headershelper-command-or-drops-its-output).

#### Marketplace key aliases

On Claude Code v2.1.232 or later, you can write `extraKnownMarketplaces` as `additionalMarketplaces` and `strictKnownMarketplaces` as `allowedMarketplaces`. Claude Code treats each alias as follows:

* Earlier versions ignore the alias, so keep the canonical spelling in a file that older versions also read, such as a managed settings file for a fleet with mixed Claude Code versions.
* In any settings file that accepts the canonical key, Claude Code reads the alias exactly as it reads the canonical key.
* Claude Code may rewrite `additionalMarketplaces` to `extraKnownMarketplaces` when it updates the file.
* If you set both spellings in one file, Claude Code uses the canonical value and ignores the alias.

### `pluginConfigs`

Store the non-sensitive answers you give a plugin's [`userConfig`](/docs/en/plugins/manifest-reference#user-configuration) configuration dialog, keyed by plugin ID. Claude Code writes this key to your user settings when you fill in the dialog, so you don't need to edit it by hand. Claude Code stores sensitive options in the macOS Keychain instead, falling back to `~/.claude/.credentials.json` when the Keychain rejects the write; on platforms without a supported keychain, it stores them in `~/.claude/.credentials.json`.

* **Scope**: [`User or managed`](#scopes)
* **Type**: object mapping a plugin ID to an object with an `options` field, mapping each option name to a string, number, Boolean, or array of strings, and an optional `mcpServers` field holding per-server user configuration values in the same shape
* **Default**: unset

This example stores the `api_endpoint` option for the `deployer` plugin from `acme-tools`:

```json settings.json theme={null}
{
  "pluginConfigs": {
    "deployer@acme-tools": {
      "options": {
        "api_endpoint": "https://api.example.com"
      }
    }
  }
}
```

Built-in plugins store their options under the same key with an `@builtin` suffix. For example, the [**Project instructions**](/docs/en/memory#choose-which-instruction-files-load) setting that controls whether Claude Code reads `AGENTS.md` files is `pluginConfigs["cc-plugin-agents-md@builtin"].options.instructionFiles`. Before v2.1.285, the plugin's ID was `agents-md@builtin`. Later versions read an entry under either ID.

Claude Code ignores project and local entries because it substitutes these values into plugin hook, MCP, and LSP configurations, and a cloned repository must not be able to supply them.

### `prependPlugins`

List the managed plugins whose [mods](/docs/en/plugins/mods/overview) run before every mod a user installs, in the listed order. When you set this key in managed settings, name `sec-default@builtin` in the list to keep the built-in guard. In managed settings, Claude Code skips an id whose plugin doesn't count as your organization's. See [Install your organization's mods and set the order](/docs/en/plugins/mods/admin#install-your-organizations-mods) for those conditions and for how the two ordering keys work together.

* **Scope**: [`User or managed`](#scopes). Claude Code reads the key from managed settings. It reads the key from user settings only on a machine with no managed settings or `managed-mcp.json` file, in a session whose credential isn't a Team or Enterprise `/login`. It ignores the key in project and local settings and in a `--settings` file.
* **Type**: array of `plugin-name@marketplace-name` strings
* **Default**: unset

```json managed-settings.json theme={null}
{
  "extraKnownMarketplaces": {
    "acme-tools": {
      "source": { "source": "directory", "path": "/opt/acme/claude-plugins" }
    }
  },
  "enabledPlugins": { "acme-guard@acme-tools": true },
  "prependPlugins": ["acme-guard@acme-tools", "sec-default@builtin"]
}
```

### `appendPlugins`

List the managed plugins whose [mods](/docs/en/plugins/mods/overview) run after every mod a user installs, in the listed order. An id listed in both `prependPlugins` and `appendPlugins` is prepended. In managed settings, Claude Code skips an id whose plugin doesn't [count as your organization's](/docs/en/plugins/mods/admin#install-your-organizations-mods).

* **Scope**: [`User or managed`](#scopes). Claude Code reads the key from managed settings. It reads the key from user settings only on a machine with no managed settings or `managed-mcp.json` file, in a session whose credential isn't a Team or Enterprise `/login`. It ignores the key in project and local settings and in a `--settings` file.
* **Type**: array of `plugin-name@marketplace-name` strings
* **Default**: unset

```json managed-settings.json theme={null}
{
  "extraKnownMarketplaces": {
    "acme-tools": {
      "source": { "source": "directory", "path": "/opt/acme/claude-plugins" }
    }
  },
  "enabledPlugins": { "acme-audit@acme-tools": true },
  "appendPlugins": ["acme-audit@acme-tools"]
}
```

## MCP

Control which MCP servers Claude Code connects to and which an organization allows. See [Connect to external tools with MCP](/docs/en/mcp) and [Managed MCP configuration](/docs/en/managed-mcp).

### `allowAllClaudeAiMcps`

Load the [claude.ai connectors](/docs/en/mcp#use-mcp-servers-from-claude-ai) Claude Code fetches itself alongside a deployed `managed-mcp.json`. Without this key, `managed-mcp.json` takes exclusive control of MCP servers and suppresses those connectors.

* **Scope**: [`Managed`](#scopes). Users can't re-enable connectors that exclusive control suppressed.
* **Type**: Boolean
  * `true`: Claude Code loads the claude.ai connectors alongside a deployed `managed-mcp.json`
  * `false`: a deployed `managed-mcp.json` takes exclusive control of MCP servers and suppresses the claude.ai connectors [Claude Code fetches itself](/docs/en/mcp#how-connectors-reach-claude-code)
* **Default**: `false`, so a deployed `managed-mcp.json` suppresses the claude.ai connectors Claude Code fetches itself

```json managed-settings.json theme={null}
{
  "allowAllClaudeAiMcps": true
}
```

[`allowedMcpServers`](#allowedmcpservers) and [`deniedMcpServers`](#deniedmcpservers) still apply to the connectors this key loads. Connectors delivered to a [cloud session](/docs/en/claude-code-on-the-web) whose host carries a `managed-mcp.json`, such as a self-hosted runner, stay suppressed. See [Allow claude.ai connectors alongside the managed set](/docs/en/managed-mcp#allow-claude-ai-connectors-alongside-the-managed-set).

### `allowClaudeInChromeWithManagedMcp`

Let the built-in [Claude in Chrome](/docs/en/chrome) server run alongside a deployed `managed-mcp.json`. Without this key, a deployed `managed-mcp.json` blocks Claude in Chrome in terminal sessions. Requires Claude Code v2.1.282 or later.

* **Scope**: [`Managed`](#scopes), from the device's own managed settings only: an MDM-deployed plist or HKLM registry key, or a system `managed-settings.json` file
* **Type**: Boolean
  * `true`: the built-in Claude in Chrome server can run alongside a deployed `managed-mcp.json`
  * `false`: a deployed `managed-mcp.json` blocks Claude in Chrome in terminal sessions
* **Default**: `false`

```json managed-settings.json theme={null}
{
  "allowClaudeInChromeWithManagedMcp": true
}
```

In terminal sessions, a [`deniedMcpServers`](#deniedmcpservers) entry for `claude-in-chrome` still blocks the server with this key on. See [Allow Claude in Chrome alongside the managed set](/docs/en/managed-mcp#allow-claude-in-chrome-alongside-the-managed-set).

### `allowedMcpConfigFlagServers`

Let an app such as Xcode start Claude Code while you keep the [`disableSideloadFlags`](#disablesideloadflags) setting on. With that setting on, Claude Code exits when the app passes its [MCP servers](/docs/en/mcp) with the [`--mcp-config`](/docs/en/cli-reference#cli-flags) flag. To allow those servers, list their names in `allowedMcpConfigFlagServers`. Requires Claude Code v2.1.359 or later, including in Xcode, which runs a separate copy of Claude Code.

When the app passes a listed server, Claude Code skips any plugins passed with the `--plugin-dir` flag. It still rejects the app's `--mcp-config` servers if you deploy a [`managed-mcp.json`](/docs/en/managed-mcp#servers-passed-with-mcp-config-or-strict-mcp-config) file.

* **Scope**: [`Managed`](#scopes). Set the same list in each [admin source](/docs/en/managed-settings#how-claude-code-combines-managed-sources) that sets `disableSideloadFlags`. If you add the list to a source that doesn't, Claude Code might ignore the rest of your policy.
* **Type**: array of strings, each the exact name of an MCP server
* **Default**: unset

This example allows Xcode's MCP server, which is named `xcode-tools`:

```json managed-settings.json theme={null}
{
  "disableSideloadFlags": true,
  "allowedMcpConfigFlagServers": ["xcode-tools"]
}
```

Claude Code checks only a server's name, so a user can load any server with `--mcp-config` by giving it a name that you list. To limit which servers can run, list their commands or URLs in a [managed allowlist](/docs/en/managed-mcp#restrict-the-allowlist-to-managed-settings-only).

If you set the [`allowedMcpServers`](#allowedmcpservers) allowlist, add the app's server there too. For Xcode in its default location, use `{ "serverCommand": ["/Applications/Xcode.app/Contents/Developer/usr/bin/mcpbridge"] }`, or `{ "serverName": "xcode-tools" }` if you list your other [stdio servers](/docs/en/mcp#option-3-add-a-local-stdio-server) by name.

### `allowedMcpServers`

Allowlist the MCP servers users can add. Claude Code blocks servers that don't match an entry, including plugin servers and servers that a user passes with `--mcp-config`. [Some servers skip the allowlist](/docs/en/managed-mcp#servers-that-skip-the-allowlist-check), such as [`managedMcpServers`](#managedmcpservers) entries. To check which sessions apply the list to claude.ai connectors, see [How connectors reach Claude Code](/docs/en/mcp#how-connectors-reach-claude-code).

* **Scope**: [`Any file`](#scopes). For servers users add, entries from every file merge into one allowlist unless [`allowManagedMcpServersOnly`](#allowmanagedmcpserversonly) is set. To keep users from adding entries, deploy both keys in managed settings.
* **Type**: array of objects, each with exactly one key. Use `serverName`, a string limited to letters, numbers, hyphens, and underscores; `serverCommand`, an array of the command and its arguments matched exactly; or `serverUrl`, a URL pattern with `*` wildcards
* **Default**: unset, so the [`deniedMcpServers`](#deniedmcpservers) setting and [other MCP restrictions](/docs/en/managed-mcp#choose-a-pattern) decide which servers are blocked; an empty merged list blocks every server users add

This example allows only the stdio server that the listed `npx` command starts:

```json settings.json theme={null}
{
  "allowedMcpServers": [
    { "serverCommand": ["npx", "-y", "@modelcontextprotocol/server-filesystem"] }
  ]
}
```

Once the allowlist contains any `serverCommand` entry, a stdio server must match a `serverCommand` entry. Once the allowlist contains any `serverUrl` entry, a remote server must match a `serverUrl` entry. See [Policy-based control with allowlists and denylists](/docs/en/managed-mcp#policy-based-control-with-allowlists-and-denylists).

### `allowManagedMcpServersOnly`

Make the managed allowlist the only one that applies. Users can still block servers with [`deniedMcpServers`](#deniedmcpservers) entries in their user settings.

* **Scope**: [`Managed`](#scopes)
* **Type**: Boolean
  * `true`: Claude Code reads `allowedMcpServers` from managed settings alone and ignores allowlists in user, project, and local settings
  * `false`: allowlists from every settings scope merge
* **Default**: `false`

This example locks the allowlist to managed settings and allows only the server named `github`:

```json managed-settings.json theme={null}
{
  "allowManagedMcpServersOnly": true,
  "allowedMcpServers": [
    { "serverName": "github" }
  ]
}
```

Users can still add MCP servers of their own; only servers that match the managed allowlist load. See [Restrict the allowlist to managed settings only](/docs/en/managed-mcp#restrict-the-allowlist-to-managed-settings-only).

### `deniedMcpServers`

Block specific MCP servers. An entry in managed or user settings blocks a matching server that Claude Code [loads itself](/docs/en/managed-mcp#how-a-server-is-evaluated). The entry can block servers from `managed-mcp.json` or [`managedMcpServers`](#managedmcpservers), and the claude.ai connectors [Claude Code fetches itself](/docs/en/mcp#how-connectors-reach-claude-code).

* **Scope**: [`Any file`](#scopes). For servers users add, entries from every file merge into one denylist. To keep users from removing entries, deploy them in managed settings.
* **Type**: array of objects, each with exactly [one key](/docs/en/managed-mcp#match-servers-by-url-command-or-name): `serverName`, `serverCommand`, or `serverUrl`. Denylist `serverName` entries also accept a claude.ai connector's display name, such as `"claude.ai Slack"`
* **Default**: unset, so no server is blocked; an empty array also blocks nothing

```json settings.json theme={null}
{
  "deniedMcpServers": [
    { "serverName": "filesystem" }
  ]
}
```

A denied server stays blocked even if it matches an [`allowedMcpServers`](#allowedmcpservers) entry. See [Policy-based control with allowlists and denylists](/docs/en/managed-mcp#policy-based-control-with-allowlists-and-denylists).

### `desktopMcpServersListScope`

Choose where the desktop app checks the [MCP servers that users add to it](/docs/en/managed-mcp#local-servers-in-claude-desktop) against your managed [`allowedMcpServers`](#allowedmcpservers) and [`deniedMcpServers`](#deniedmcpservers) lists. Requires Claude Desktop v6.28899.2 or later.

* **Scope**: [`Managed`](#scopes). Set it, with the same value, in each source that contains your lists, apart from a [Claude apps gateway policy](/docs/en/claude-apps-gateway-config#what-goes-in-cli), and nowhere else
* **Type**: string
  * `"code"`: both lists, in local Code tab sessions
  * `"all"`: both lists, in local Code tab sessions. Also in Chat and Cowork, for servers in `claude_desktop_config.json` but not desktop extensions. In Claude Desktop v7.37095.0 or later, also in SSH sessions
  * `"off"`: the denylist only, in local Code tab sessions
* **Default**: unset, which counts as `"code"`

To use `"off"`, set it in server-managed settings or in an MDM or OS-level policy. Use a managed settings file only on a device with no MDM or OS-level policy and no [Claude Code value in the HKCU registry](/docs/en/managed-settings#where-each-mechanism-stores-the-policy). If you set it elsewhere, or set [`managedSourcesBehavior`](#managedsourcesbehavior) to `"merge"` in any managed source, Claude Desktop can read `"off"` as `"all"`.

This example also checks `claude_desktop_config.json` servers in Chat and Cowork against your allowlist:

```json managed-settings.json theme={null}
{
  "allowedMcpServers": [{ "serverName": "tickets" }],
  "desktopMcpServersListScope": "all"
}
```

### `disableDirectMcpSkills`

Turn [skills from MCP servers](/docs/en/mcp#turn-on-skills-for-an-organization) on or off for your organization. This key covers every server except claude.ai connectors. For connectors, an Owner uses the **Skills over MCP** switch in [**Organization settings > Connectors**](https://claude.ai/admin-settings/connectors) instead. Skills from MCP servers require Claude Code v2.1.331 or later, or v2.1.347 or later for connectors.

On January 21, 2027, MCP skills [turn on by default for Team and Enterprise plans](/docs/en/mcp#mcp-skills-default-change). To keep MCP skills off for servers other than connectors, set this key to `true` before that date.

* **Scope**: [`Managed`](#scopes). If you use several [managed sources](/docs/en/managed-settings#how-claude-code-combines-managed-sources), set `false` in the highest-ranked one. Claude Code ignores a `false` in the Windows HKCU registry
* **Type**: Boolean
  * `true`: turns off skills from these servers. The servers keep their tools, and claude.ai connectors keep their skills
  * `false`: on Team and Enterprise plans, allows these skills. They stay off for servers you lock out with `strictPluginOnlyCustomization`, and if your organization isn't [eligible](/docs/en/mcp#requirements-for-skills-from-mcp-servers). On other plans, `false` is the same as unset
  * `false` on a cloud provider: allows these skills in Claude Code v2.1.347 or later. Read the [endpoint and compliance checks](/docs/en/mcp#mcp-skills-on-cloud-providers) first
* **Default**: unset. These skills are off on cloud providers and for Team and Enterprise members who sign in to claude.ai with `/login`. For other sign-ins, see [MCP skill availability](/docs/en/mcp#requirements-for-skills-from-mcp-servers)

This example allows these skills:

```json managed-settings.json theme={null}
{
  "disableDirectMcpSkills": false
}
```

If any [admin source](/docs/en/managed-settings#keys-read-from-every-admin-source) sets `true`, the skills stay off.

Anthropic doesn't scan these skills. They can contain instructions or code that cause Claude to take unintended actions, including through [prompt injection](/docs/en/security#protect-against-prompt-injection). Set this to `false` only if you trust the servers your members add.

### `disableClaudeAiConnectors`

Turn off the [claude.ai MCP connectors](/docs/en/mcp#use-mcp-servers-from-claude-ai) [Claude Code fetches itself](/docs/en/mcp#how-connectors-reach-claude-code). A `true` in any settings file applies, so a project-level `false` can't override a user- or managed-level `true`.

* **Scope**: [`Any file`](#scopes)
* **Type**: Boolean
  * `true`: Claude Code turns those connectors off
  * `false`: the same as unset; Claude Code fetches your connectors unless another settings file or `ENABLE_CLAUDEAI_MCP_SERVERS` turns them off
* **Default**: `false`, so Claude Code fetches your connectors
* **Per-session overrides**: [`ENABLE_CLAUDEAI_MCP_SERVERS`](/docs/en/env-vars) set to `false` turns connectors off for one session; whichever of the two turns them off, the other can't turn them back on

```json settings.json theme={null}
{
  "disableClaudeAiConnectors": true
}
```

Servers you pass explicitly with `--mcp-config` are unaffected. To block individual connectors instead of all of them, use [`deniedMcpServers`](#deniedmcpservers). See [Disable claude.ai connectors](/docs/en/mcp#disable-claude-ai-connectors).

### `disabledMcpjsonServers`

Reject specific servers defined in a project's `.mcp.json` file. When you list a server in any settings file that a session loads, the session skips it without asking you.

* **Scope**: [`Any file`](#scopes)
* **Type**: array of strings, the server names as they appear in `.mcp.json`
* **Default**: unset

```json settings.json theme={null}
{
  "disabledMcpjsonServers": ["filesystem"]
}
```

When you reject a server in the approval dialog, Claude Code writes this key to `.claude/settings.local.json`, and the server's [status](/docs/en/mcp#server-status) shows as rejected. Rejection takes precedence over [`enabledMcpjsonServers`](#enabledmcpjsonservers) and [`enableAllProjectMcpServers`](#enableallprojectmcpservers).

### `enableAllProjectMcpServers`

Approve every MCP server defined in project `.mcp.json` files without a prompt. Claude Code writes this key to `.claude/settings.local.json` when you choose to approve all servers in the approval dialog.

* **Scope**: [`Any file`](#scopes). In a folder whose trust dialog you haven't accepted, Claude Code honors it from user settings, managed settings, and `--settings` and ignores it in the shared project file, both in the session and for `claude mcp list` and `claude mcp get`; [Project server approvals and workspace trust](/docs/en/mcp#project-server-approvals-and-workspace-trust) says when an untracked `.claude/settings.local.json` counts too.
* **Type**: Boolean
  * `true`: Claude Code approves every MCP server defined in project `.mcp.json` files without a prompt
  * `false`: interactive terminal sessions ask you to approve each [pending](/docs/en/mcp#server-status) server. See [Project scope](/docs/en/mcp#project-scope) for some sessions that connect it without asking and how to keep it out. In a trusted folder, a `false` in a higher-precedence file overrides a `true` in a lower one; in a folder you haven't trusted, a `true` in any honored file is enough
* **Default**: unset, so interactive terminal sessions ask the same way

```json settings.json theme={null}
{
  "enableAllProjectMcpServers": true
}
```

A [`disabledMcpjsonServers`](#disabledmcpjsonservers) entry still rejects a server.

### `enabledMcpjsonServers`

Approve specific servers defined in project `.mcp.json` files so Claude Code connects them without asking. Claude Code writes this key to `.claude/settings.local.json` when you approve a server in the approval dialog.

* **Scope**: [`Any file`](#scopes). In a folder whose trust dialog you haven't accepted, Claude Code honors it from user settings, managed settings, and `--settings` and ignores it in the shared project file, both in the session and for `claude mcp list` and `claude mcp get`; [Project server approvals and workspace trust](/docs/en/mcp#project-server-approvals-and-workspace-trust) says when an untracked `.claude/settings.local.json` counts too.
* **Type**: array of strings, the server names as they appear in `.mcp.json`
* **Default**: unset

This example approves the `memory` and `github` servers from the project's `.mcp.json`:

```json settings.json theme={null}
{
  "enabledMcpjsonServers": ["memory", "github"]
}
```

A [`disabledMcpjsonServers`](#disabledmcpjsonservers) entry still rejects a server.

### `managedMcpServers`

Provide remote MCP servers to every user from managed settings. Users keep the servers they add themselves. They can [turn off the ones you provide](/docs/en/managed-mcp#what-users-can-see-and-change) but can't edit or remove them. Requires Claude Code v2.1.259 or later.

* **Scope**: [`Managed`](#scopes). Claude Code ignores the key with a warning in user, project, and local settings. It doesn't read the key in the Claude Desktop app's Code tab on a third-party deployment or in the app's Cowork sessions.
* **Type**: object keyed by server name. Each entry has the `.mcp.json` shape for an `http` or `sse` server: a required `https://` `url`, and optionally `headers`, `oauth`, and the other HTTP and SSE options. Claude Code drops entries that fail validation, and [What an entry can contain](/docs/en/managed-mcp#what-an-entry-can-contain) lists the conditions
* **Default**: unset, so managed settings provide no servers

This example provides one HTTP server named `search`:

```json managed-settings.json theme={null}
{
  "managedMcpServers": {
    "search": {
      "type": "http",
      "url": "https://search.example.com/mcp"
    }
  }
}
```

For precedence, how provided servers combine with `managed-mcp.json` and the allow and deny lists, and what users see, see [Provide servers through managed settings](/docs/en/managed-mcp#provide-servers-through-managed-settings).

## Agents, sessions, and worktrees

Set the default agent, control teammates and cross-session messaging, and configure worktrees. See [Subagents](/docs/en/sub-agents) and [Worktrees](/docs/en/worktrees).

### `agent`

Run the main thread as a named [subagent](/docs/en/sub-agents#invoke-subagents-explicitly), so Claude Code applies that subagent's system prompt, tool restrictions, and model to your session. The same key sets the default agent for sessions you dispatch from `claude agents`.

* **Scope**: [`Any file`](#scopes)
* **Type**: string, the name of a built-in or custom agent
* **Default**: unset
* **Per-session overrides**: `--agent` takes precedence over this key for one session

```json settings.json theme={null}
{
  "agent": "code-reviewer"
}
```

### `crossSessionInbound`

Choose whether this session delivers, holds, or refuses the incoming messages listed under [Control inbound messages](/docs/en/cross-session-messaging#control-inbound-messages), such as a `SendMessage` message from another session.

* **Scope**: [`Any file`](#scopes). A project's files can block more messages than your managed, `--settings`, or user value does, but never fewer:
  * `.claude/settings.local.json`: applies even over managed settings and the `--settings` flag
  * `.claude/settings.json`: applies unless one of these sets the key:
    * The `--settings` flag
    * A `.claude/settings.local.json` that git doesn't track. If this file sets `accept`, Claude Code ignores the key in both project files.
    * Managed settings other than the user-writable [Windows HKCU registry](/docs/en/managed-settings#where-each-mechanism-stores-the-policy)
* **Type**: string, one of:
  * `"accept"`: Claude Code delivers the message to Claude
  * `"hold"`: Claude Code shows a notice for the message without delivering it
  * `"refuse"`: Claude Code discards the message
* **Default**: unset, so Claude Code [decides per message](/docs/en/cross-session-messaging#control-inbound-messages)

This example holds messages from your other sessions:

```json settings.json theme={null}
{
  "crossSessionInbound": "hold"
}
```

Claude Code reads managed settings, the `--settings` flag, and user settings in that order and applies the first value found. When none of those sources sets a value, a project's `hold` or `refuse` replaces the per-message default. Before v2.1.361, no other source could override a `hold` or `refuse` in `.claude/settings.json` to let more messages through.

When you set a value Claude Code doesn't recognize, it [warns you](/docs/en/errors#crosssessioninbound-must-be-one-of-accept-hold-refuse) and handles that value according to its source:

* **In a user, project, local, or `--settings` file**: Claude Code treats the value as a `hold` in that file. If your other settings result in `refuse`, it still refuses messages. Fix or remove the unrecognized value to clear the hold.
* **In [managed settings](/docs/en/managed-settings)**: Claude Code treats the value as `refuse` until an administrator fixes it

### `disableAgentView`

Turn off [background agents and agent view](/docs/en/agent-view): `claude agents`, `--bg`, `/background`, and the on-demand supervisor. Set it in [managed settings](/docs/en/managed-settings) to enforce it for an organization.

* **Scope**: [`Any file`](#scopes)
* **Type**: Boolean
  * `true`: Claude Code turns off `claude agents`, `--bg`, `/background`, and the on-demand supervisor
  * `false`: agent view is available
* **Default**: unset, so agent view is available
* **Per-session overrides**: [`CLAUDE_CODE_DISABLE_AGENT_VIEW`](/docs/en/env-vars) turns agent view off for one session; whichever of the two turns it off, the other can't turn it back on

```json settings.json theme={null}
{
  "disableAgentView": true
}
```

### `isolatePeerMachines`

Require your explicit approval before Claude's `SendMessage` reaches one of your sessions beyond this machine; see [Require approval for cross-machine messages](/docs/en/cross-session-messaging#require-approval-for-cross-machine-messages). The approval prompt appears even in [`bypassPermissions` mode](/docs/en/permission-modes#skip-all-checks-with-bypasspermissions-mode).

* **Scope**: [`Any file`](#scopes). A `true` in managed settings, `--settings`, `.claude/settings.local.json`, or user settings applies over any `false`. A `true` in `.claude/settings.json` applies unless one of these sets `false`:
  * The `--settings` flag
  * A `.claude/settings.local.json` that git doesn't track
  * Managed settings other than the user-writable [Windows HKCU registry](/docs/en/managed-settings#where-each-mechanism-stores-the-policy)
* **Type**: Boolean
  * `true`: Claude Code asks for your approval before Claude's `SendMessage` reaches one of your sessions beyond this machine
  * `false`: cross-machine messages skip this approval
* **Default**: unset, so cross-machine messages skip this approval

```json settings.json theme={null}
{
  "isolatePeerMachines": true
}
```

The cross-machine `SendMessage` approval requires Claude Code v2.1.224 or later. Before v2.1.361, a `true` in `.claude/settings.json` applied over any `false`.

### `processWrapper`

On macOS and Linux, place a corporate launcher command in front of the [background processes Claude Code starts](/docs/en/corporate-launcher#what-the-launcher-covers). Claude Code appends its own command line when it runs the launcher. The launcher must `exec` into Claude Code and follow the [launcher contract](/docs/en/corporate-launcher#the-launcher-contract). Requires Claude Code v2.1.210 or later.

* **Scope**: [`User or managed`](#scopes)
* **Type**: string, the launcher command as an argv prefix, such as an absolute path with optional arguments
* **Default**: unset, so background processes start unwrapped
* **Per-session overrides**: the [`CLAUDE_CODE_PROCESS_WRAPPER`](/docs/en/env-vars) variable takes precedence over this key. Background sessions use the launcher that the [background service](/docs/en/agent-view#the-supervisor-process) started with

```json settings.json theme={null}
{
  "processWrapper": "/opt/corp/launcher --profile claude"
}
```

### `teammateMode`

Choose where Claude Code shows [agent team](/docs/en/agent-teams) teammates: inside your main terminal pane, or in split panes when your terminal supports them. See [Choose a display mode](/docs/en/agent-teams#choose-a-display-mode).

* **Scope**: [`Any file`](#scopes). Claude Code also reads a value left in `~/.claude.json` by older versions.
* **Type**: string, one of:
  * `"in-process"`: teammates run inside your main terminal pane
  * `"auto"`: split panes when you're running inside tmux, or inside iTerm2 with `it2` on your `PATH` or tmux installed; in-process otherwise
  * `"tmux"`: on macOS, Linux, or WSL, split panes using tmux or iTerm2, detected from your terminal
  * `"iterm2"`: iTerm2 native split panes through the `it2` CLI
* **Default**: `"in-process"`
* **Per-session overrides**: `--teammate-mode` takes precedence over this key for one session

```json settings.json theme={null}
{
  "teammateMode": "auto"
}
```

### `worktree`

Configure how Claude Code creates and manages [git worktrees](/docs/en/worktrees) for `--worktree`, the `EnterWorktree` tool, and isolated subagents and background sessions.

* **Scope**: [`Any file`](#scopes), except [`location`](#worktree-location)
* **Type**: object with `baseRef`, `symlinkDirectories`, `sparsePaths`, `bgIsolation`, and `location`
* **Default**: unset

This example branches new worktrees from your current `HEAD` and symlinks `node_modules` into each one:

```json settings.json theme={null}
{
  "worktree": {
    "baseRef": "head",
    "symlinkDirectories": ["node_modules"]
  }
}
```

To copy gitignored files like `.env` into new worktrees, add a [`.worktreeinclude` file](/docs/en/worktrees#copy-gitignored-files-into-worktrees) to your project root instead of a setting.

### `worktree.baseRef`

Choose which ref new worktrees branch from. `"fresh"` branches from `origin/<default-branch>` for a clean tree matching the remote; `"head"` branches from your current local `HEAD`, so unpushed commits and feature-branch state are present in the worktree.

* **Scope**: [`Any file`](#scopes)
* **Type**: string, one of:
  * `"fresh"`: new worktrees branch from `origin/<default-branch>`
  * `"head"`: new worktrees branch from your current local `HEAD`, including unpushed commits
* **Default**: `"fresh"`

```json settings.json theme={null}
{
  "worktree": {
    "baseRef": "head"
  }
}
```

Inside a linked worktree, `"head"` resolves to that worktree's `HEAD`, not the main checkout's.

### `worktree.symlinkDirectories`

Symlink directories from the main repository into git worktrees that the `--worktree` flag, `EnterWorktree` tool, [isolated subagents](/docs/en/worktrees#isolate-subagents-with-worktrees), and background sessions create, so you don't duplicate large directories on disk.

* **Scope**: [`Any file`](#scopes)
* **Type**: array of strings, directory paths relative to the repository root
* **Default**: unset, so Claude Code symlinks no directories

This example symlinks `node_modules` and `.cache` from the main repository:

```json settings.json theme={null}
{
  "worktree": {
    "symlinkDirectories": ["node_modules", ".cache"]
  }
}
```

### `worktree.sparsePaths`

Check out the listed directories through git sparse-checkout, in the git worktrees that the `--worktree` flag, the `EnterWorktree` tool, [isolated subagents](/docs/en/worktrees#isolate-subagents-with-worktrees), and background sessions create. Claude Code writes those directories plus root-level files to disk, which is faster in large monorepos; see [Check out only the directories you need](/docs/en/large-codebases#check-out-only-the-directories-you-need).

* **Scope**: [`Any file`](#scopes)
* **Type**: array of strings, directory paths relative to the repository root
* **Default**: unset, so each worktree checks out the whole tree

Include `.claude` in the list so that each worktree also has the repository's `.claude/settings.json` and `.claude/rules/`.

This example checks out `.claude`, `packages/my-app`, and `shared/utils`, plus root-level files:

```json settings.json theme={null}
{
  "worktree": {
    "sparsePaths": [".claude", "packages/my-app", "shared/utils"]
  }
}
```

While a sparse worktree exists, git enables `extensions.worktreeConfig` in the repository's shared `.git/config`.

### `worktree.bgIsolation`

Choose how [background sessions](/docs/en/agent-view#how-file-edits-are-isolated) isolate their file edits. If you moved a session to the background with `←` or `/background`, that session edits files in place whatever this key says. Set `"none"` for a repository where git worktrees are impractical.

* **Scope**: [`Any file`](#scopes)
* **Type**: string, one of:
  * `"worktree"`: Claude Code blocks `Edit` and `Write` under the session's current directory in the main checkout until the session calls the `EnterWorktree` tool
  * `"none"`: background jobs edit the working copy directly
* **Default**: `"worktree"`

```json settings.json theme={null}
{
  "worktree": {
    "bgIsolation": "none"
  }
}
```

Outside a git repository, a [`WorktreeCreate` hook](/docs/en/worktrees#non-git-version-control) that fails releases the block so the session can edit the working directory in place.

### `worktree.location`

Choose the folder on a remote machine where [Desktop SSH sessions](/docs/en/desktop-ssh) create their worktrees, instead of `<project-root>/.claude/worktrees/`. Only the desktop app reads this key: `--worktree`, the `EnterWorktree` tool, isolated subagents, and background sessions ignore it. Requires Claude Desktop v1.44121.0 or later.

* **Scope**: [`User`](#scopes), in `~/.claude/settings.json` on the remote machine
* **Type**: string, an absolute path or one that starts with `~/`
* **Default**: unset, so worktrees go inside the project

This example sets the folder to `~/worktrees`:

```json settings.json theme={null}
{
  "worktree": {
    "location": "~/worktrees"
  }
}
```

A **Worktree folder** set on the SSH connection in Desktop takes precedence. If your organization restricts which folders sessions may use, Desktop keeps worktrees inside the project.

## Remote, desktop, and notifications

Configure Remote Control, cloud environments, the desktop app, and the notifications Claude Code sends when it needs you. See [Remote Control](/docs/en/remote-control).

### `agentPushNotifEnabled`

Allow Claude to send a push notification to your phone when it decides one is worth sending, for example when a long task finishes. In a local session, Claude can send one while [Remote Control](/docs/en/remote-control) is connected. Appears in `/config` as **Push when Claude decides**. You see that row only with [feature-flag fetching](/docs/en/env-vars#features-that-need-feature-flag-fetching) on.

* **Scope**: [`Any file`](#scopes). Claude Code also reads a value left in `~/.claude.json` by older versions.
* **Type**: Boolean
* **Default**: unset, so Claude Code uses the value saved to your account, or `false` if none is saved

```json settings.json theme={null}
{
  "agentPushNotifEnabled": true
}
```

You don't receive notifications with this key alone. To set them up, follow the steps in [Mobile push notifications](/docs/en/remote-control#mobile-push-notifications).

If you run sessions under a [`claude remote-control`](/docs/en/remote-control#start-a-remote-control-session) server, they follow the value saved to your account rather than this key. To change that value, run `/config` in a Claude Code session in your terminal and turn **Push when Claude decides** on or off. If the toggle already shows the value you want, change it and change it back so that Claude Code saves that value to your account.

### `awaySummaryEnabled`

Show a one-line session recap when you return to the terminal after a few minutes away. Set it to `false`, or turn off **Session recap** in `/config`, to stop the recap.

* **Scope**: [`Any file`](#scopes)
* **Type**: Boolean
  * `true`: you see a one-line session recap when you return after a few minutes away
  * `false`: Claude Code shows no recap
* **Default**: unset, so the recap is on
* **Per-session overrides**: [`CLAUDE_CODE_ENABLE_AWAY_SUMMARY`](/docs/en/env-vars) takes precedence over this key for one session, in either direction

```json settings.json theme={null}
{
  "awaySummaryEnabled": false
}
```

Claude Code never shows the recap in non-interactive mode.

### `disableArtifact`

> [!WARNING]
>
> Deprecated, and replaced by [`enableArtifact`](#enableartifact). Claude Code still honors `disableArtifact: true` as equivalent to `enableArtifact: false`, and ignores `disableArtifact: false`.

Use [`enableArtifact`](#enableartifact) instead to turn off the [Artifact](/docs/en/artifacts) tool, which publishes session output as a private web page on claude.ai. When you turn the **Artifacts** row off in `/config`, Claude Code writes `enableArtifact` to your user settings and clears this key.

* **Scope**: [`Any file`](#scopes)
* **Type**: Boolean
  * `true`: Claude Code turns the Artifact tool off for every session the file applies to, and no other file turns it back on
  * `false`: ignored; to leave the tool on, remove the key
* **Default**: unset, so the tool follows your account's [availability](/docs/en/artifacts#availability)
* **Per-session overrides**: [`CLAUDE_CODE_DISABLE_ARTIFACT`](/docs/en/env-vars) set to `1` turns the tool off for one session

```json settings.json theme={null}
{
  "disableArtifact": true
}
```

[Disable artifacts](/docs/en/artifacts#disable-artifacts) lists every way to turn the tool off.

### `disableDeepLinkRegistration`

Stop Claude Code from registering the `claude-cli://` protocol handler with the operating system. [Deep links](/docs/en/deep-links) let external tools open a Claude Code session with a pre-filled prompt. Set this in environments where protocol handler registration is restricted or managed separately.

* **Scope**: [`Any file`](#scopes)
* **Type**: the string `"disable"`
* **Default**: unset, so Claude Code registers the handler

```json settings.json theme={null}
{
  "disableDeepLinkRegistration": "disable"
}
```

### `disableDesktopLocalSessions`

Turn off Code sessions that run on the device in the [desktop app](/docs/en/desktop#local-sessions-on-managed-devices), for deployments where developers should work on remote machines over SSH. With the key set to `true`, users see this in the Code tab:

* **Environment selector**: the entry for the user's computer is grayed out and unselectable, with the tooltip **Disabled by your organization**. On Windows the WSL entry is grayed out the same way, though whether WSL sessions run on a managed device at all is [governed separately](/docs/en/admin-setup#wsl-sessions-in-claude-code-desktop).
* **New sessions**: default to the first [SSH connection](/docs/en/desktop-ssh) if one is configured
* **Sessions on the device**: the app refuses to start or resume a session on the device, including an SSH connection back to the same machine
* **SSH sessions to other hosts and cloud sessions**: unaffected

The desktop app reads this key; the terminal CLI ignores it. Requires Claude Desktop v1.37937.0 or later.

* **Scope**: [`Managed`](#scopes). If you deliver server-managed settings, [set it there and on each computer](/docs/en/desktop#keys-that-apply-from-server-managed-settings-and-managed-settings-on-a-computer). Otherwise, the desktop app reads the key from [one managed source](/docs/en/managed-settings#how-claude-code-combines-managed-sources) by default.
* **Type**: Boolean. Use the JSON Boolean `true`.
  * `true`: the desktop app offers no on-device Code sessions; existing local sessions stay listed but can't continue
  * `false`: local sessions stay available, though `true` in the other place can turn them off
* **Default**: unset, so local sessions are available

```json managed-settings.json theme={null}
{
  "disableDesktopLocalSessions": true
}
```

Pair it with [`sshConfigs`](#sshconfigs) so users have a working connection, and with [`sshHostAllowlist`](#sshhostallowlist) to limit which hosts they can reach.

If you add a device's first [admin source](/docs/en/managed-settings#how-claude-code-combines-managed-sources) to deploy this key, Claude Code can stop applying the policy that Claude Desktop supplies, such as its egress allowlist. To keep that policy, see [Let an embedding host add policy](/docs/en/managed-settings#let-an-embedding-host-add-policy).

### `disableRemoteControl`

Turn off [Remote Control](/docs/en/remote-control): Claude Code then refuses `claude remote-control`, the `--remote-control` flag, auto-start, and the in-session toggle. Place it in [managed settings](/docs/en/managed-settings) for per-device MDM enforcement.

* **Scope**: [`Any file`](#scopes). A `true` from any scope applies even when a higher scope sets `false`, on Claude Code v2.1.339 or later.
* **Type**: Boolean
  * `true`: Claude Code refuses `claude remote-control`, the `--remote-control` flag, auto-start, and the in-session toggle
  * `false`: Remote Control stays available unless another settings source turns it off
* **Default**: `false`

```json settings.json theme={null}
{
  "disableRemoteControl": true
}
```

If you deploy `disableRemoteControl` only to employees' computers, [Desktop SSH sessions](/docs/en/desktop#ssh-sessions) can still connect to Remote Control, because Claude Code runs on the remote machine and reads that machine's settings.

### `disableRemotePreviewScripts`

Keep scripts from running when people [open an HTML file](/docs/en/desktop#preview-html-files-in-ssh-and-wsl-sessions) in an SSH or WSL session, in the desktop app's Browser pane or [**Files** pane](/docs/en/desktop#open-and-edit-files). With the key set to `true`, the file pane shows the file as code. External browsing in the Browser pane is unaffected.

The desktop app reads this key; the terminal CLI ignores it. Requires Claude Desktop v5.1231.0 or later for the Browser pane, and v7.37095.0 or later for the file pane. To stop scripts in the Browser pane's HTML previews on versions before v5.1231.0, also set [`disableBrowserExternalNavigation`](#disablebrowserexternalnavigation), which turns off external browsing too. Before you set `disableBrowserExternalNavigation`, check [how it affects Cowork and chat](/docs/en/desktop#external-browsing-settings-also-apply-to-cowork-and-chat).

* **Scope**: [`Managed`](#scopes). The desktop app doesn't read the key from the remote machine or the WSL distribution.
* **Type**: Boolean; only the JSON Boolean `true` takes effect
  * `true`: in SSH and WSL sessions, HTML previews in the Browser pane don't run scripts. The file pane opens those sessions' HTML files as code.
  * `false`: the key doesn't turn scripts off
* **Default**: unset, so the key has no effect

If the computer that runs the desktop app receives no other Claude Code managed settings, also set [`parentSettingsBehavior`](#parentsettingsbehavior) to `"merge"` in the managed settings that you create. On Windows, if you create a managed settings file, users also lose WSL sessions until you [allow them](/docs/en/admin-setup#wsl-sessions-in-claude-code-desktop). [Turn off scripts in SSH and WSL previews for your organization](/docs/en/desktop#turn-off-scripts-in-ssh-and-wsl-previews-for-your-organization) explains both and says where to set the key.

This example shows the key alone, as you'd add it to managed settings that a computer already receives:

```json managed-settings.json theme={null}
{
  "disableRemotePreviewScripts": true
}
```

The desktop app ignores any other value, and a value that isn't a Boolean, such as the string `"true"` or `1`, also logs a warning.

### `enableArtifact`

Turn off the [Artifact](/docs/en/artifacts) tool, which publishes session output as a private web page on claude.ai. When you turn the **Artifacts** row off in `/config`, Claude Code writes this key to your user settings, so you don't usually edit it by hand.

* **Scope**: [`Any file`](#scopes). Every file can turn the tool off, and none can turn it back on.
* **Type**: Boolean
  * `false`: Claude Code turns the Artifact tool off for every session the file applies to
  * `true`: the same as leaving the key unset, because it never overrides a `false` from another file, from [`CLAUDE_CODE_DISABLE_ARTIFACT`](/docs/en/env-vars), or from your organization's [admin setting](/docs/en/artifacts#manage-artifacts-for-your-organization)
* **Default**: unset, so the tool follows your account's [availability](/docs/en/artifacts#availability)

```json settings.json theme={null}
{
  "enableArtifact": false
}
```

While a source other than your own user settings keeps the tool turned off, Claude Code hides the **Artifacts** row in `/config`, because turning it on there wouldn't change anything. [Disable artifacts](/docs/en/artifacts#disable-artifacts) lists every way to turn the tool off.

### `inputNeededNotifEnabled`

Get a push notification on your phone when a permission prompt or question is waiting for your input. In a local session, Claude Code sends these only while [Remote Control](/docs/en/remote-control) is connected. Appears in `/config` as **Push when actions required**.

* **Scope**: [`Any file`](#scopes). Claude Code also reads a value left in `~/.claude.json` by older versions.
* **Type**: Boolean
* **Default**: unset

```json settings.json theme={null}
{
  "inputNeededNotifEnabled": true
}
```

You see the `/config` row only with [feature-flag fetching](/docs/en/env-vars#features-that-need-feature-flag-fetching) on.

If you set this key in `~/.claude/settings.json`, the **Push when actions required** row in `/config` shows that value. To save a value to your account, which notifications follow, change the row. If it already shows the value you want, change it and change it back. To set up notifications, follow the steps in [Mobile push notifications](/docs/en/remote-control#mobile-push-notifications).

### `preferredNotifChannel`

Choose how Claude Code notifies you when a task completes or a permission prompt is waiting. A [mod's notifications](/docs/en/plugins/mods/api#show-something-without-starting-a-turn) use the same setting. Appears in `/config` as **Local notifications**.

* **Scope**: [`Any file`](#scopes). Claude Code also reads a value left in `~/.claude.json` by older versions.
* **Type**: string, one of:
  * `"auto"`: Claude Code sends a desktop notification when it detects iTerm2, Ghostty, or Kitty, rings the bell in Terminal.app only when its audible bell is off, and does nothing elsewhere
  * `"terminal_bell"`: Claude Code rings the bell character in any terminal
  * `"iterm2"`: Claude Code sends an iTerm2 desktop notification
  * `"iterm2_with_bell"`: Claude Code sends an iTerm2 desktop notification and rings the bell
  * `"kitty"`: Claude Code sends a Kitty desktop notification
  * `"ghostty"`: Claude Code sends a Ghostty desktop notification
  * `"notifications_disabled"`: Claude Code sends no notification
* **Default**: `"auto"`

```json settings.json theme={null}
{
  "preferredNotifChannel": "terminal_bell"
}
```

With `"auto"`, Claude Code sends a desktop notification when it detects iTerm2, Ghostty, or Kitty. In Terminal.app it rings the bell character only when you have turned Terminal's audible bell off, and in other terminals it does nothing. Set `"terminal_bell"` to ring the bell character in any terminal. See [Get a terminal bell or notification](/docs/en/terminal-config#get-a-terminal-bell-or-notification).

### `remote.defaultEnvironmentId`

Pick the default [cloud environment](/docs/en/cloud-environments) for cloud sessions you create from the CLI, such as with `claude --cloud`. Claude Code writes this key to your user settings when you pick an environment with [`/remote-env`](/docs/en/cloud-environments#select-an-environment-from-the-cli).

* **Scope**: [`Any file`](#scopes). For a self-hosted environment ID, user or managed settings, or the `--settings` flag only.
* **Type**: string, an environment ID such as `env_...` or `ccpool_...`
* **Default**: unset, so Claude Code [picks an environment from your list](/docs/en/cloud-environments#the-default-environment)
* **Per-session overrides**: `--environment` with a `ccpool_` ID takes precedence over this key for the one cloud session it creates

This example picks an Anthropic-hosted environment:

```json settings.json theme={null}
{
  "remote": {
    "defaultEnvironmentId": "env_0123abcd"
  }
}
```

An Anthropic-hosted environment ID, which starts with `env_`, follows the standard settings precedence, so a value in a repository's project settings overrides your user-level pick.

Claude Code ignores a [self-hosted environment](/docs/en/self-hosted-environments) ID, which starts with `ccpool_`, in a repository's project or local settings. This keeps a checked-in file from steering sessions onto a self-hosted environment you didn't choose. Run `/remote-env` to see which value Claude Code ignored.

### `remoteControlAtStartup`

Connect [Remote Control](/docs/en/remote-control) automatically when each interactive session starts, instead of waiting for `/remote-control`. Set it to `true` to turn auto-connect on, `false` to turn it off. Appears in `/config` as **Enable Remote Control for all sessions**.

* **Scope**: [`Any file`](#scopes). Claude Code also reads a value left in `~/.claude.json` by older versions.
* **Type**: Boolean
  * `true`: Claude Code connects Remote Control automatically when each interactive session starts, depending on [where you set the key](/docs/en/remote-control#enable-remote-control-for-all-sessions)
  * `false`: Claude Code waits for `/remote-control`
* **Default**: unset, so the [auto-connect default](/docs/en/remote-control#enable-remote-control-for-all-sessions) applies
* **Per-session overrides**: the `--remote-control` flag turns Remote Control on for one session even when this key is `false`

```json settings.json theme={null}
{
  "remoteControlAtStartup": true
}
```

Claude Code ignores a `true` from project or local settings, so a repository can turn auto-connect off for its checkout but can't turn it on. For the full per-scope behavior, see [Enable Remote Control for all sessions](/docs/en/remote-control#enable-remote-control-for-all-sessions) and the [security keys where the stricter value applies](/docs/en/settings#security-keys-where-the-stricter-value-applies).

### `sshConfigs`

Add SSH connections to the [Desktop](/docs/en/desktop-ssh-admin#pre-configure-ssh-connections-for-your-team) environment selector. Administrators use `sshConfigs` to distribute shared connections to a team. Users can select a managed connection and [set their own **Worktree folder**](/docs/en/desktop-ssh#set-the-worktree-folder-on-an-existing-connection) for it. They can't edit its other fields or delete it in the app.

* **Scope**: [`User or managed`](#scopes). The desktop app reads this key. By default, it reads managed connections from [one managed source](/docs/en/managed-settings#how-claude-code-combines-managed-sources).
* **Type**: array of objects, each with required `id`, `name`, and `sshHost` and optional `sshPort` and `sshIdentityFile`
* **Default**: unset

This example adds one connection named `Dev VM` that connects to `dev.example.com`:

```json settings.json theme={null}
{
  "sshConfigs": [
    {
      "id": "dev-vm",
      "name": "Dev VM",
      "sshHost": "dev.example.com"
    }
  ]
}
```

### `sshHostAllowlist`

Limit the hosts a [Desktop SSH session](/docs/en/desktop-ssh-admin#restrict-which-ssh-hosts-users-can-connect-to) can connect to. Only the Desktop app reads this key; the CLI doesn't. Patterns are case-insensitive: `*` matches any host, `*.example.com` matches `example.com` and every subdomain, and anything else is an exact match against the hostname after `~/.ssh/config` resolution. An empty array turns SSH sessions off.

With Claude Desktop v3.1623.0 or later, a session's [jump hosts](/docs/en/desktop-ssh-admin#allow-jump-hosts) have to match a pattern too.

* **Scope**: [`Managed`](#scopes). If you deliver server-managed settings, set the same list there and on each computer: see [Which SSH host allowlists apply](/docs/en/desktop#which-ssh-host-allowlists-apply). Without server-managed settings, Desktop reads the key from [one managed source](/docs/en/managed-settings#how-claude-code-combines-managed-sources) by default. Desktop doesn't read this key from a policy helper, so [set it in the policy or file that names the helper](#keys-that-only-claude-desktop-uses).
* **Type**: array of hostname patterns
* **Default**: unset, so any host is allowed. With a [third-party provider](/docs/en/third-party-integrations), SSH sessions are off by default. To turn them on, see [Enable SSH remote sessions](https://claude.com/docs/third-party/claude-desktop/ssh-remote-sessions#enable-ssh-remote-sessions).

This example allows `devboxes.example.com` and its subdomains, plus the exact host `bastion.example.com`:

```json managed-settings.json theme={null}
{
  "sshHostAllowlist": ["*.devboxes.example.com", "bastion.example.com"]
}
```

A value that Desktop can't read as a list of hosts, such as `true` or an object, counts as an empty array until you correct it, except `null`, which counts as unset. Requires Claude Desktop v2.26454.0 or later.

If you set [`managedSourcesBehavior`](#managedsourcesbehavior) to `"merge"` in your highest-ranked source, Desktop combines the lists from every [admin source](/docs/en/managed-settings#how-claude-code-combines-managed-sources) and can allow a host that matches only one of them. If you set an empty array in one source, SSH sessions can stay on for the hosts another source lists.

### `sshHostCommands`

Add SSH connections whose host comes from a command to the [Desktop](/docs/en/desktop-ssh-admin#create-an-ssh-connection-from-a-command) environment selector. When you create a connection or create another machine for it, Desktop runs the entry's command on your computer and connects to the host that the command prints.

Requires Claude Desktop v3.6556.0 or later on macOS or Linux, or v4.16336.0 or later on Windows, signed in with a Claude account. On Windows, Desktop also has to [connect through the OpenSSH client](/docs/en/desktop-ssh#use-your-ssh-configuration).

* **Scope**: [`User or managed`](#scopes). Only the desktop app reads this key. It reads managed entries from [one managed settings file or MDM policy](/docs/en/desktop-ssh-admin#distribute-commands-to-your-team) on the computer, and ignores the key in [server-managed settings](/docs/en/server-managed-settings).
* **Type**: array of objects, each with required `id`, `name`, and `command` and optional `sshIdentityFile` and `startDirectory`. Desktop doesn't read `command` as shell syntax, so pipes and variables don't work: [write it as a program and its arguments](/docs/en/desktop-ssh-admin#write-the-command).
  * `id`: up to 64 ASCII letters, digits, `.`, `_`, and `-`, starting with a letter or digit. Use an `id` that no other entry in `sshHostCommands` or [`sshConfigs`](#sshconfigs) has. Desktop keeps the connection's host under it, so if you change it, the connection starts over with no host, its machines keep running, and Desktop can [still connect to them](/docs/en/desktop-ssh-admin#remove-an-entry).
  * `name`: the connection's name in the environment selector, up to 200 characters on one line
  * `sshIdentityFile`: path to your private key, such as `~/.ssh/id_ed25519`. Omit it to use your SSH configuration or SSH agent.
  * `startDirectory`: the default folder on the remote machine. Start it with `/` or `~/`, or use `~`.
* **Default**: unset

This example adds one connection named `Dev box`, where `acme-dev create` stands for your own tool:

```json settings.json theme={null}
{
  "sshHostCommands": [
    {
      "id": "devbox",
      "name": "Dev box",
      "command": "acme-dev create"
    }
  ]
}
```

On Windows, [start the command with the program's full path](/docs/en/desktop-ssh-admin#write-the-command-on-windows).

Before Claude Code v2.1.307, the Edit tool refused a change that added this key to a valid settings file, with the error `Unrecognized field: sshHostCommands`. On those versions, add the key in a text editor instead; Claude Code loads a file that holds the key. In Desktop, the version that counts is the [Code tab's Claude Code version](/docs/en/desktop#claude-code-version-in-the-code-tab), not your terminal's.

## Authentication and providers

Supply credentials through helper scripts and, for organizations, force a login method or organization. See [Authentication](/docs/en/authentication).

### `allowedAdminConsoleOrgUUIDs`

List the [Enterprise Admin Console](https://claude.com/docs/third-party/claude-desktop/admin-console-claude-code) organizations whose settings a managed machine accepts when a developer signs in. Claude Code refuses a sign-in to any other Enterprise Admin Console organization. Requires Claude Code v2.1.336 or later.

If developers in the listed organizations use `ANTHROPIC_API_KEY`, `ANTHROPIC_AUTH_TOKEN`, or `apiKeyHelper`, set this key and remove [`forceLoginOrgUUID`](#forceloginorguuid) and [`forceLoginMethod`](#forceloginmethod), which [block those credentials](/docs/en/authentication#restrict-login-to-your-organization). The `allowedAdminConsoleOrgUUIDs` key doesn't limit claude.ai or Claude Console logins. On v2.1.337 or later, also list each claude.ai or Claude Console organization whose [server-managed settings](/docs/en/server-managed-settings) should apply in full on the machine.

* **Scope**: [`Managed`](#scopes). Set it in the MDM policy if the machine has one, otherwise in a managed settings file. Claude Code ignores the key in HKCU, in server-managed settings, in `policyHelper` output, and in a source that also sets `forceLoginOrgUUID`.
* **Type**: string, one UUID, or array of strings, several UUIDs
* **Default**: unset

This example accepts settings from one organization:

```json managed-settings.json theme={null}
{
  "allowedAdminConsoleOrgUUIDs": ["xxxxxxxx-xxxx-xxxx-xxxx-xxxxxxxxxxxx"]
}
```

### `allowedProviders`

List the services a machine may reach Claude through, such as the Anthropic API, Amazon Bedrock, or an LLM gateway. A session on a provider that isn't listed is refused at startup, at login, and when it next contacts the API, so switching to an unlisted provider mid-session is refused too. The [refusal message](/docs/en/errors#managed-settings-dont-allow-this-api-provider) names what selected the provider and the steps to continue. Requires Claude Code v2.1.285 or later.

* **Scope**: [`Managed`](#scopes). A list that the machine's own admin sources set, MDM policies and managed settings files, keeps applying when server-managed settings also deliver one: a session may then use only the providers on both lists, so a server-managed list can narrow what the machine allows but never widen it. Which machine source's `allowedProviders` counts follows [how Claude Code combines managed sources](/docs/en/managed-settings#how-claude-code-combines-managed-sources). A list delivered through server-managed settings alone reaches only the sessions that [fetch server-managed settings](/docs/en/server-managed-settings#platform-availability).
* **Type**: array of strings, each one of:
  * `"anthropic"`: the Anthropic API on Anthropic's own host, through a claude.ai or Console sign-in or an API key. Pair it with [`forceLoginMethod`](#forceloginmethod) or [`forceLoginOrgUUID`](#forceloginorguuid) to also restrict the sign-in. Desktop's Cowork [on the user's machine](/docs/en/managed-settings#where-and-when-a-policy-applies) counts as `"anthropic"` when signed in to claude.ai, so without it in the machine's list, Cowork [is refused at start](/docs/en/errors#managed-settings-dont-allow-this-api-provider). To let Cowork start, add it, which also opens this list to direct Anthropic sessions.
  * `"bedrock"`: [Amazon Bedrock](/docs/en/amazon-bedrock)
  * `"vertex"`: [Google Cloud's Agent Platform](/docs/en/google-vertex-ai), formerly Vertex AI
  * `"foundry"`: [Microsoft Foundry](/docs/en/microsoft-foundry)
  * `"anthropicAws"`: [Claude Platform on AWS](/docs/en/claude-platform-on-aws)
  * `"anthropicGoogleCloud"`: [Claude Models on Google Cloud (Anthropic managed)](/docs/en/claude-models-on-google-cloud-anthropic-managed)
  * `"mantle"`: the Amazon Bedrock [Mantle endpoint](/docs/en/amazon-bedrock#use-the-mantle-endpoint). A session that [runs Mantle alongside the Invoke API](/docs/en/amazon-bedrock#run-mantle-alongside-the-invoke-api) uses both providers, so list `"bedrock"` and `"mantle"` together for it
  * `"customEndpoint"`: the Anthropic API or a cloud provider's API sent to another host, such as an [LLM gateway](/docs/en/llm-gateway) named by `ANTHROPIC_BASE_URL` or by a provider's endpoint variable such as `ANTHROPIC_BEDROCK_BASE_URL`. Claude Code admits it only for the exact value a managed [`env`](#env) block pins
  * `"gateway"`: a [Cloud gateway](/docs/en/claude-apps-gateway) sign-in
* **Default**: unset, so any provider can be used

```json managed-settings.json theme={null}
{
  "allowedProviders": ["anthropic", "bedrock"]
}
```

Each cloud provider's entry means that provider's own service, including its regional, FIPS, and private endpoints.

An entry Claude Code doesn't recognize as a provider name is dropped and reported, and the rest of the list stays enforced. With an empty list, or one whose every entry is unrecognized, Claude Code refuses every provider and doesn't start on the machine.

#### Endpoints that need a pin in managed `env`

A pin is an endpoint variable's value set in a managed [`env`](#env) block. When a session sends a provider's traffic somewhere other than that provider's own service, Claude Code admits it only if the session's value is the same as the pin. These endpoints need one:

* **`"customEndpoint"` sessions**: the variable that names the host, such as `ANTHROPIC_BASE_URL`
* **Amazon Bedrock**: the AWS SDK's `AWS_ENDPOINT_URL`, `AWS_ENDPOINT_URL_BEDROCK`, and `AWS_ENDPOINT_URL_BEDROCK_RUNTIME` variables when they point outside Bedrock's own service. The session stays under `"bedrock"` rather than `"customEndpoint"`
* **A gateway sign-in's URL**: the [`forceLoginGatewayUrl`](#forcelogingatewayurl) value in the machine's own managed settings also counts as the pin

Which `env` blocks count as pins depends on where the list is set:

* **An administrator source on the machine sets a list**: only the `env` blocks of the machine's own administrator sources count
* **Only server-managed settings set a list**: an `env` value in those server-managed settings counts too

The list doesn't judge a cloud provider's credential and tenancy variables or the network path, such as `HTTPS_PROXY` and certificate settings.

### `allowNestedModelAccessUnderForceLogin`

Let `claude -p` commands in a self-hosted runner's sessions use [`--nested-model-access`](/docs/en/self-hosted-environments-reference#runner-cli-flags) on a host whose managed settings set [`forceLoginOrgUUID`](#forceloginorguuid), or set [`forceLoginMethod`](#forceloginmethod) to `"claudeai"`. Requires Claude Code v2.1.327 or later.

Set this key on runner hosts only. Any program on the machine can pose as the runner, so with this key set to `true`, `forceLoginOrgUUID` and `forceLoginMethod` aren't a security boundary.

* **Scope**: [`Managed`](#scopes). Set it in the MDM policy if the machine has one, otherwise in a managed settings file. If a [`policyHelper`](#policyhelper) supplies the machine's settings, set it in the helper's output. Claude Code ignores the key in server-managed settings and the [HKCU registry](/docs/en/managed-settings#where-each-mechanism-stores-the-policy).
* **Type**: Boolean
* **Default**: unset

This example allows nested model access on a host that restricts login to one organization:

```json managed-settings.json theme={null}
{
  "forceLoginOrgUUID": "xxxxxxxx-xxxx-xxxx-xxxx-xxxxxxxxxxxx",
  "allowNestedModelAccessUnderForceLogin": true
}
```

### `apiKeyHelper`

Run your own command to produce the credential Claude Code sends with model requests. Claude Code runs the command through the system shell, `/bin/sh` on macOS and Linux and `cmd` on Windows, and sends its output as both the `X-Api-Key` and `Authorization: Bearer` headers. Use it for dynamic or rotating credentials, such as short-lived tokens fetched from a vault.

* **Scope**: [`Any file`](#scopes)
* **Type**: string, a shell command line
* **Default**: unset, so Claude Code doesn't run a helper

```json settings.json theme={null}
{
  "apiKeyHelper": "/bin/generate_temp_api_key.sh"
}
```

Claude Code caches the value and reruns the command in these cases:

* After the cache lifetime, five minutes by default or the interval you set with [`CLAUDE_CODE_API_KEY_HELPER_TTL_MS`](/docs/en/env-vars).
* When a request to the Anthropic API, directly or through an [LLM gateway](/docs/en/llm-gateway), fails with `401` or `403`.
* When a request through an LLM gateway fails with `401`, but not `403`, and you set [`CLAUDE_CODE_SKIP_VERTEX_AUTH`](/docs/en/env-vars) for Google Cloud's Agent Platform, `CLAUDE_CODE_SKIP_ANTHROPIC_AWS_AUTH` for Claude Platform on AWS, or `CLAUDE_CODE_SKIP_MANTLE_AUTH` for Amazon Bedrock Mantle. Requires Claude Code v2.1.318 or later.
* Before sending a request to the Anthropic API, directly or through an LLM gateway, when the cached output is a JWT that expired after the helper produced it. Requires Claude Code v2.1.246 or later.

The last three cases apply only when the helper's output is the credential Claude Code sends and `ANTHROPIC_AUTH_TOKEN` isn't set.

In interactive sessions, when the command comes from project or local settings, Claude Code doesn't run it until you accept the workspace trust prompt. See [Credential management](/docs/en/authentication#credential-management).

### `awsAuthRefresh`

Run your own command, such as `aws sso login`, to refresh the credentials in your `.aws` directory when the ones Claude Code has for [Amazon Bedrock](/docs/en/amazon-bedrock) stop working. Claude Code checks the current credentials against STS first and runs the command only when that check fails, then reads the refreshed `.aws` directory.

When the check fails at the same time in several Claude Code processes that use the same command and credentials, such as separate terminals or IDE windows, one process runs the command and the rest wait for that run instead of starting their own. A process that has waited 60 seconds with a request pending runs the command itself. To turn this off, set [`CLAUDE_CODE_DISABLE_AUTH_REFRESH_LOCK`](/docs/en/env-vars) to `1`.

* **Scope**: [`Any file`](#scopes)
* **Type**: string, a shell command line
* **Default**: unset, so Claude Code doesn't refresh AWS credentials for you

```json settings.json theme={null}
{
  "awsAuthRefresh": "aws sso login --profile myprofile"
}
```

Use this key when your refresh flow writes to `.aws`; use [`awsCredentialExport`](#awscredentialexport) when it prints credentials instead. See [advanced credential configuration](/docs/en/amazon-bedrock#advanced-credential-configuration).

### `awsCredentialExport`

Run your own command that prints AWS credentials as JSON, so Claude Code can call [Amazon Bedrock](/docs/en/amazon-bedrock) with credentials that don't live in your `.aws` directory. Claude Code accepts the `aws sts` output shape and the flat `aws configure export-credentials` shape, and scopes the credentials to its own Bedrock client. The shell commands Claude runs can still see your ambient credentials.

* **Scope**: [`Any file`](#scopes)
* **Type**: string, a shell command line
* **Default**: unset, so Claude Code uses the ambient AWS credential chain

```json settings.json theme={null}
{
  "awsCredentialExport": "/bin/generate_aws_grant.sh"
}
```

Unlike [`awsAuthRefresh`](#awsauthrefresh), Claude Code always runs this command when it's set, without checking the ambient credentials first. See [advanced credential configuration](/docs/en/amazon-bedrock#advanced-credential-configuration).

### `customHeadersHelper`

Run your own command to generate HTTP headers, for a gateway that requires a short-lived token in an extra header. The command must print a JSON object of string values, such as `{"X-Workspace-Token": "abc123"}`. Sessions that get their provider from [Claude Desktop's configuration](https://claude.com/docs/third-party/claude-desktop/configuration) or the [Enterprise Admin Console](https://claude.com/docs/third-party/claude-desktop/admin-console-claude-code) ignore this key. Requires Claude Code v2.1.341 or later.

Claude Code adds the headers to model requests, including ones that don't go to your gateway. If you set the key in a [managed settings file or MDM policy](/docs/en/managed-settings#delivery-mechanisms), they also go on [Claude apps gateway](/docs/en/claude-apps-gateway#send-a-short-lived-token-in-an-extra-header) requests such as sign-in. Other traffic, such as MCP, WebFetch, plugin marketplace, and telemetry requests, doesn't carry the headers. Requests that carry them don't follow redirects.

* **Scope**: [`User or managed`](#scopes). If managed settings set [`ANTHROPIC_CUSTOM_HEADERS`](/docs/en/env-vars), Claude Code ignores this key outside managed settings. A command you set in the same managed settings file or MDM policy as [`forceLoginGatewayUrl`](#forcelogingatewayurl) takes precedence over [server-managed settings](/docs/en/server-managed-settings#settings-precedence).
* **Type**: string, an absolute executable path or a shell command line
* **Default**: unset

```json settings.json theme={null}
{
  "customHeadersHelper": "/usr/local/bin/gateway-headers.sh"
}
```

#### When the `customHeadersHelper` command reruns

Claude Code caches the headers and reruns the command for a request in these cases:

* The headers are older than five minutes, or the interval you set with the [`CLAUDE_CODE_CUSTOM_HEADERS_HELPER_TTL_MS`](/docs/en/env-vars) environment variable
* A JSON Web Token (JWT) in the headers expires within 30 seconds, and had more than 30 seconds left when the command printed it
* The request fails with `401` or `403`. If the new headers differ, Claude Code resends the request once.

#### When the `customHeadersHelper` command fails

Your command fails if, for example, it exits with a nonzero code, takes longer than 30 seconds, or sets an `Authorization`, `Host`, `x-api-key`, `If-*`, or `anthropic-*` header.

What happens to requests depends on why the command ran:

* **A rerun after five minutes or [the interval you set](#when-the-customheadershelper-command-reruns)**: requests keep the previous headers
* **The first run, or a rerun for an expiring JWT, `401`, or `403`**: requests go out without the command's headers, and `/status` shows the error

### `enforceAnthropicSignIn`

Require a claude.ai login on Anthropic's API, or an [Enterprise Admin Console](https://claude.com/docs/third-party/claude-desktop/admin-console-claude-code) sign-in. An Enterprise Admin Console sign-in meets the requirement only when you list your organization in [`forceLoginOrgUUID`](#forceloginorguuid) or [`allowedAdminConsoleOrgUUIDs`](#allowedadminconsoleorguuids) and leave [`policyHelper`](#policyhelper) unset. Requires Claude Code v2.1.329 or later.

The key also stops Claude Desktop sessions that run on a cloud provider or gateway, so read [Require the sign-in with managed settings](https://claude.com/docs/third-party/claude-desktop/admin-console-claude-code#require-the-sign-in-with-managed-settings) first.

* **Scope**: [`Managed`](#scopes). Set it in a managed settings file, where it applies even beneath server-managed settings. If the machine also has an MDM policy, set it there. Claude Code ignores the key in server-managed settings, HKCU, and policy helper output.
* **Type**: Boolean
* **Default**: unset

```json managed-settings.json theme={null}
{
  "forceLoginOrgUUID": "xxxxxxxx-xxxx-xxxx-xxxx-xxxxxxxxxxxx",
  "enforceAnthropicSignIn": true
}
```

### `forceLoginMethod`

Restrict which kind of account users can log in with, or send them to a [cloud gateway](/docs/en/claude-apps-gateway) to log in. To keep developers' claude.ai logins inside one organization, set this key in managed settings and pair it with [`forceLoginOrgUUID`](#forceloginorguuid).

If you set it to `"claudeai"` in any settings file, Claude Code also stops offering the [keyless Console sign-in](/docs/en/authentication#sign-in-without-an-api-key) in the sessions that file applies to. With `"console"` alone, people can still reach the keyless sign-in after a failed login. To stop Claude Code offering it, see [Stop offering the keyless sign-in on managed machines](/docs/en/authentication#stop-offering-the-keyless-sign-in-on-managed-machines), which also lists what else `forceLoginOrgUUID` changes.

* **Scope**: [`Any file`](#scopes). Claude Code honors `"gateway"` from the same sources as [`forceLoginGatewayUrl`](#forcelogingatewayurl).
* **Type**: string, one of:
  * `"claudeai"`: claude.ai sign-in
  * `"console"`: Claude Console sign-in. For Claude Desktop's own sign-in, see [Restrict sign-in to Claude Console](/docs/en/desktop#restrict-sign-in-to-claude-console).
  * `"gateway"`: Claude Code sends people to a cloud gateway instead of a first-party login
* **Default**: unset, so developers pick a login method

```json settings.json theme={null}
{
  "forceLoginMethod": "claudeai"
}
```

The [VS Code extension](/docs/en/vs-code), the Agent SDK, `claude setup-token`, and `/install-github-app` apply the `forceLoginMethod` restriction. The terminal's interactive login screen, reached by `/login` or first-run onboarding, can pre-select the method without enforcing it. See [Restrict login to your organization](/docs/en/authentication#restrict-login-to-your-organization) for how each login path, environment credentials, and third-party providers are handled.

When a managed source on the machine sets `"gateway"`, Claude Code doesn't accept a leftover login, API key, or `apiKeyHelper` credential as a sign-in. See [Administrator policy requires a Cloud gateway sign-in](/docs/en/errors#administrator-policy-requires-a-cloud-gateway-sign-in) for the message each one produces.

These sessions don't need the gateway sign-in:

* A session where you select a cloud provider through `CLAUDE_CODE_USE_BEDROCK` or a similar environment variable
* A session whose host app supplies the provider, such as [Claude Desktop on 3P](https://claude.com/docs/third-party/claude-desktop/overview)

### `forceLoginGatewayUrl`

Set the gateway URL the `/login` Cloud gateway screen connects to, so people reach your [cloud gateway](/docs/en/claude-apps-gateway) without typing its address. The screen has no URL field: with this key set, it shows your gateway URL and connects when the person presses Enter; without it, it tells them to contact their IT administrator.

If you set this key or `forceLoginMethod: "gateway"` in a managed source on the machine, `/login` opens on the Cloud gateway screen with no login-method picker. See [Administrator policy requires a Cloud gateway sign-in](/docs/en/errors#administrator-policy-requires-a-cloud-gateway-sign-in) for what happens to a leftover first-party login or API key. Set both keys so the screen connects.

* **Scope**: [`User or managed`](#scopes). Read from a managed source on the machine: `managed-settings.json`, the macOS plist or Windows HKLM registry, or a policy helper. On a machine with none of those, Claude Code v2.1.295 or later also reads it from [user settings](/docs/en/claude-apps-gateway#set-the-gateway-url-in-user-settings). Claude Code ignores it in HKCU and server-managed settings.
* **Type**: string, a full URL including the scheme
* **Default**: unset

```json managed-settings.json theme={null}
{
  "forceLoginGatewayUrl": "https://claude-gateway.example.com"
}
```

If the value isn't a valid URL, the sign-in screen reports it, and the rest of the managed settings file still applies. See [Set the gateway URL](/docs/en/claude-apps-gateway#set-the-gateway-url).

### `forceLoginOrgUUID`

Set this key in a managed source to require claude.ai account logins to belong to an Anthropic organization that you list. Use a single UUID for one organization, or an array for several. From any settings file, Claude Code also uses a single UUID to pre-select that organization during a claude.ai or Claude Console login.

If you set the key in any settings file, Claude Code stops offering the [keyless Console sign-in](/docs/en/authentication#sign-in-without-an-api-key) in the sessions that file applies to.

* **Scope**: [`Any file`](#scopes). In a settings file that isn't a managed source, Claude Code doesn't check which organization a login belongs to, and a single UUID pre-selects the organization during login.
* **Type**: string, one UUID, or array of strings, several UUIDs
* **Default**: unset, so any organization can log in

This example accepts logins from either of two organizations without pre-selecting one:

```json managed-settings.json theme={null}
{
  "forceLoginOrgUUID": ["xxxxxxxx-xxxx-xxxx-xxxx-xxxxxxxxxxxx", "yyyyyyyy-yyyy-yyyy-yyyy-yyyyyyyyyyyy"]
}
```

If a managed source sets an empty array, or a value that isn't a string or an array of strings, users who sign in with an Anthropic account can't start Claude Code or complete a login. They see a message that names `forceLoginOrgUUID` and tells them to contact their administrator. A [`policyHelper`](#policyhelper) that emits a value of the wrong type [fails its run](#helper-failures) instead.

See [Restrict login to your organization](/docs/en/authentication#restrict-login-to-your-organization) for how Claude Code treats Claude Console logins, the other login paths, and environment credentials.

### `gatewayInternalNetworks`

Declare the public IPv4 blocks that your organization numbers its internal network from, so `/login` accepts a [cloud gateway](/docs/en/claude-apps-gateway) there. Requires Claude Code v2.1.268 or later.

Without this key, `/login` connects to any gateway on a private address and nothing else. With it, `/login` also accepts a gateway inside a listed block, over a direct connection only. The machine's own address on that connection must also be inside the same block.

* **Scope**: [`Managed`](#scopes). Read only from a source on the machine: `managed-settings.json`, the macOS plist or Windows HKLM registry, or a policy helper. Claude Code ignores it in HKCU and server-managed settings.
* **Type**: array of strings, at most four IPv4 CIDR blocks, each `/8` to `/32`, not overlapping one another, and none overlapping private space.
* **Default**: unset, so `/login` accepts only gateways on private addresses

```json managed-settings.json theme={null}
{
  "gatewayInternalNetworks": ["203.0.113.0/24"]
}
```

Replace the documentation range in the example with your own block. Claude Code refuses the documentation ranges, the ranges that VPN and NAT64 clients use locally, and reserved space that no network is numbered from, such as multicast.

If an entry is invalid, or the value isn't a list of strings, `/login` names the problem and refuses new gateway sign-ins on the machine until you fix the value. See [Allow a gateway on public address space you own](/docs/en/claude-apps-gateway#allow-a-gateway-on-public-address-space-you-own) for the full rules and what developers see.

### `gcpAuthRefresh`

Run your own command to refresh Application Default Credentials for a Google Cloud provider, such as [Google Cloud's Agent Platform](/docs/en/google-vertex-ai), when Claude Code finds they've expired or can't be loaded.

When several Claude Code processes that use the same command and credentials, such as separate terminals or IDE windows, find them expired at the same time, one process runs the command and the rest wait for that run instead of starting their own. A process that has waited 60 seconds with a request pending runs the command itself. To turn this off, set [`CLAUDE_CODE_DISABLE_AUTH_REFRESH_LOCK`](/docs/en/env-vars) to `1`.

* **Scope**: [`Any file`](#scopes)
* **Type**: string, a shell command line
* **Default**: unset, so you refresh the credentials yourself

```json settings.json theme={null}
{
  "gcpAuthRefresh": "gcloud auth application-default login"
}
```

See [advanced credential configuration](/docs/en/google-vertex-ai#advanced-credential-configuration).

### `inferenceIdpOidc`

Have developers sign in to your [LLM gateway](/docs/en/llm-gateway) with their company accounts. See [Set up sign-in with company accounts](/docs/en/llm-gateway-rollout#set-up-sign-in-with-company-accounts). Requires Claude Code v2.1.347 or later.

* **Scope**: [`Managed`](#scopes). Read only from a source on the machine: `managed-settings.json`, the macOS plist, or the Windows HKLM registry. Claude Code ignores it in a per-user registry policy, in server-managed settings, and in [policy helper](#policyhelper) output.
* **Type**: object
* **Default**: unset, so developers authenticate with a [gateway credential](/docs/en/llm-gateway-connect#set-the-credential-variable)

This example sets the key together with the gateway's address, which must start with `https`:

```json managed-settings.json theme={null}
{
  "env": {
    "ANTHROPIC_BASE_URL": "https://llm-gateway.example.com"
  },
  "inferenceIdpOidc": {
    "clientId": "YOUR_CLIENT_ID",
    "issuer": "https://login.microsoftonline.com/YOUR_TENANT_ID/v2.0"
  }
}
```

This table lists the fields of the object.

| Field | Type | Description |
| :- | :- | :- |
| `clientId` | string | Required. The client ID that your identity provider gave you |
| `issuer` | string | Your identity provider's issuer URL. Required unless you set both `authorizationUrl` and `tokenUrl` |
| `authorizationUrl` | string | Your identity provider's authorization endpoint |
| `tokenUrl` | string | Your identity provider's token endpoint |
| `bearerTokenType` | string | Which token Claude Code sends to the gateway: `"id_token"`, the default, whose audience is your client ID, or `"access_token"`, whose audience is your gateway |
| `scopes` | string | The scopes to request, separated by spaces. Required when `bearerTokenType` is `"access_token"`. The default is `openid profile email offline_access` |
| `appendOfflineAccess` | Boolean | Whether to add `offline_access` to `scopes` when `bearerTokenType` is `"access_token"`. The default is `true` |
| `resource` | string | The gateway that the access token is for, sent as an RFC 8707 resource indicator |
| `redirectHost` | string | The host in the [redirect address](/docs/en/llm-gateway-rollout#set-up-sign-in-with-company-accounts): `"127.0.0.1"`, the default, or `"localhost"` |
| `redirectPort` | number | The port in the redirect address. By default, Claude Code picks a free port for each sign-in |

In a session that uses company sign-in, Claude Code sends the gateway only that sign-in's token, and not the developer's own API key, auth token, `apiKeyHelper` output, or claude.ai login.

Claude Desktop ignores this key, and reads [one of the same name](https://claude.com/docs/third-party/claude-desktop/configuration#inferenceidpoidc) from its own configuration. If you select a cloud provider through a variable such as `CLAUDE_CODE_USE_BEDROCK`, Claude Code ignores `inferenceIdpOidc`.

### `otelHeadersHelper`

Run your own command to generate the headers Claude Code sends with OpenTelemetry exports over `http/protobuf` or `http/json`, for backends whose tokens rotate. Claude Code runs it at startup and periodically after that, and expects a JSON object of string header values on stdout.

* **Scope**: [`Any file`](#scopes)
* **Type**: string, an executable path or a shell command line
* **Default**: unset

```json settings.json theme={null}
{
  "otelHeadersHelper": "/bin/generate_otel_headers.sh"
}
```

Set the refresh interval with [`CLAUDE_CODE_OTEL_HEADERS_HELPER_DEBOUNCE_MS`](/docs/en/env-vars). See [Dynamic headers](/docs/en/monitoring-usage#dynamic-headers) for the script requirements and what happens when the helper fails.

## Updates and versioning

Choose an update channel. If you manage Claude Code for an organization, you can also pin the versions that developers can run. See [Update Claude Code](/docs/en/setup#update-claude-code).

### `autoUpdatesChannel`

Choose which [release channel](/docs/en/setup#configure-release-channel) background auto-updates and `claude update` follow. Set `"stable"` for a version that is typically about one week old and skips releases with major regressions, or `"latest"` for the most recent release.

* **Scope**: [`Any file`](#scopes). Set it in managed settings to enforce one channel across your organization.
* **Type**: string, one of:
  * `"latest"`: updates follow the most recent release
  * `"stable"`: updates follow a version that is typically about one week old and skips releases with major regressions
* **Default**: unset, so Claude Code follows `"latest"`

```json settings.json theme={null}
{
  "autoUpdatesChannel": "stable"
}
```

Claude Code writes `"stable"` to your user settings when you pick it under **Auto-update channel** in `/config`, and removes the key when you switch back to latest there. `claude install stable` and `claude install latest` also save the channel you name. Switching from `"latest"` to `"stable"` in `/config` asks whether to allow a downgrade or stay on your current version; staying sets [`minimumVersion`](#minimumversion). Homebrew installs ignore this key: the `claude-code` cask tracks stable and `claude-code@latest` tracks latest, and `claude update` defers to `brew upgrade`. To turn auto-updates off entirely, set [`DISABLE_AUTOUPDATER`](/docs/en/setup#disable-auto-updates) in `env`.

### `minimumVersion`

Keep background auto-updates and `claude update` from installing any version below the one you set. Claude Code writes this key for you when you choose to stay on your current version while switching channels in `/config`. Claude Code clears the key when you switch back to `"latest"` in `/config`.

* **Scope**: [`Any file`](#scopes). Set this key in managed settings to pin an organization-wide minimum that user and project settings can't override.
* **Type**: string, a version number such as `"2.1.323"`; a value that isn't a valid version is ignored
* **Default**: unset

This example follows the stable channel and refuses to install any version below 2.1.323:

```json settings.json theme={null}
{
  "autoUpdatesChannel": "stable",
  "minimumVersion": "2.1.323"
}
```

This key only constrains updates. To make Claude Code refuse to start below a version, also set [`requiredMinimumVersion`](#requiredminimumversion). See [Pin a minimum version](/docs/en/setup#pin-a-minimum-version).

### `requiredMaximumVersion`

Set the newest Claude Code version your organization allows to start. When the running version is newer, Claude Code exits at startup and tells the user to install an approved version through your organization's approved method. Requires Claude Code v2.1.163 or later.

* **Scope**: [`Managed`](#scopes). Claude Code ignores the key elsewhere without a warning.
* **Type**: string, a three-part version number such as `"2.1.345"`; a value that isn't a valid version is ignored
* **Default**: unset, so no ceiling applies

This example blocks startup on versions above 2.1.345:

```json managed-settings.json theme={null}
{
  "requiredMaximumVersion": "2.1.345"
}
```

On native and npm installs, background auto-updates and `claude update` skip versions above the ceiling. `claude update`, `claude install`, and `claude doctor` keep working above the ceiling so users can recover. Pair it with [`requiredMinimumVersion`](#requiredminimumversion) to enforce a range.

When the desktop app updates, its own copy of Claude Code can be newer than the ceiling, and [local sessions in the Code tab then don't start](/docs/en/desktop#version-above-your-organizations-limit). To keep that copy from changing on macOS and Windows, [turn off the desktop app's auto-updates](/docs/en/desktop#device-management-policies). The Microsoft Store still updates an install that came from it.

### `requiredMinimumVersion`

Set the oldest Claude Code version your organization allows to start. When the running version is older, Claude Code exits at startup and tells the user to update through your organization's approved method. The check runs at startup only, so a session that's already running continues. Requires Claude Code v2.1.163 or later.

* **Scope**: [`Managed`](#scopes). Claude Code ignores the key elsewhere without a warning.
* **Type**: string, a three-part version number such as `"2.1.285"`; a value that isn't a valid version is ignored
* **Default**: unset, so no floor applies

This example blocks startup on versions below 2.1.285:

```json managed-settings.json theme={null}
{
  "requiredMinimumVersion": "2.1.285"
}
```

`claude update`, `claude install`, and `claude doctor` keep working below the floor so users can recover. Pair this key with [`requiredMaximumVersion`](#requiredmaximumversion) to enforce a range.

## Tools

Control specific tools in the [Claude Code desktop app](/docs/en/desktop). The terminal CLI ignores these keys. For the tools themselves, see [Tools available to Claude](/docs/en/tools-reference).

### `allowMobileSimulatorToolsOutsideSandbox`

Let Claude use its tools for the desktop app's iOS Simulator pane where you require the [sandbox](/docs/en/sandboxing) in managed settings, with `sandbox.enabled` set to `true` and `sandbox.allowUnsandboxedCommands` set to `false`. The desktop app reads this key; the terminal CLI ignores it. Requires Claude Desktop v5.1231.0 or later.

Builds and apps that Claude starts with these tools run outside the sandbox. See [Keep simulator tools on with a required sandbox](/docs/en/desktop-ios-simulator#keep-simulator-tools-on-with-a-required-sandbox) for where to set the key.

* **Scope**: [`Managed`](#scopes)
* **Type**: Boolean; only the Boolean `true` takes effect
* **Default**: unset, so Claude's simulator tools can be off where managed settings require the sandbox

```json managed-settings.json theme={null}
{
  "allowMobileSimulatorToolsOutsideSandbox": true
}
```

### `browserExternalPageTools`

Stop Claude from using its tools to read or act on external pages in the desktop app's [Browser pane](/docs/en/desktop#browse-external-sites). People in your organization can still open external sites themselves, and local dev server previews in the Code tab keep working with Claude's tools. The desktop app reads this key; the terminal CLI ignores it.

In the desktop app's [Cowork and chat](/docs/en/desktop#external-browsing-settings-also-apply-to-cowork-and-chat), Claude can't use its tools on pages in the built-in browser, including localhost pages.

* **Scope**: [`Managed`](#scopes)
* **Type**: string, `"disabled"`; the desktop app also accepts `"disable"`, in either case
* **Default**: unset, so Claude's tools work on external pages

```json managed-settings.json theme={null}
{
  "browserExternalPageTools": "disabled"
}
```

Any other value leaves Claude's tools on, and a non-empty string that isn't one of the two accepted values logs a warning. To block external sites for people and Claude alike, set [`disableBrowserExternalNavigation`](#disablebrowserexternalnavigation) instead. See [Restrict external browsing for your organization](/docs/en/desktop#restrict-external-browsing-for-your-organization).

### `disableBrowserExternalNavigation`

Turn off external browsing in the desktop app's [Browser pane](/docs/en/desktop#browse-external-sites) for people and Claude alike. Localhost dev server previews in the Code tab keep working. In the desktop app's [Cowork and chat](/docs/en/desktop#external-browsing-settings-also-apply-to-cowork-and-chat), the built-in browser is off for people and Claude. The Browser pane's HTML previews in SSH and WSL sessions still open, but they [don't run scripts](/docs/en/desktop#turn-off-scripts-in-ssh-and-wsl-previews-for-your-organization). The desktop app reads this key; the terminal CLI ignores it.

With the key set to `true`, in SSH and WSL sessions, the [**Files** pane](/docs/en/desktop#open-and-edit-files) opens HTML files as code, which requires Claude Desktop v7.37095.0 or later.

* **Scope**: [`Managed`](#scopes)
* **Type**: Boolean; only the JSON Boolean `true` takes effect
  * `true`: the desktop app turns off external browsing in the Browser pane for people and Claude alike; localhost previews in the Code tab keep working
  * `false`: external browsing stays on
* **Default**: unset, so external browsing is on

```json managed-settings.json theme={null}
{
  "disableBrowserExternalNavigation": true
}
```

The desktop app ignores any other value, and a value that isn't a Boolean, such as the string `"true"` or `1`, also logs a warning. To leave external browsing on but keep Claude's tools off external pages, set [`browserExternalPageTools`](#browserexternalpagetools) instead. See [Restrict external browsing for your organization](/docs/en/desktop#restrict-external-browsing-for-your-organization).

If the computer that runs the desktop app receives no other Claude Code managed settings, also set [`parentSettingsBehavior`](#parentsettingsbehavior) to `"merge"` in the managed settings that you create. On Windows, if you create a managed settings file, users also lose WSL sessions until you [allow them](/docs/en/admin-setup#wsl-sessions-in-claude-code-desktop). See [Turn off scripts in SSH and WSL previews for your organization](/docs/en/desktop#turn-off-scripts-in-ssh-and-wsl-previews-for-your-organization) for the reasons.

### `disableMobileSimulatorTools`

Block Claude's tools for the desktop app's [iOS Simulator pane](/docs/en/desktop-ios-simulator#turn-off-simulator-access). Users can still use the pane manually, and nobody can turn the tools back on from inside the app. The desktop app reads this key; the terminal CLI ignores it.

* **Scope**: [`Managed`](#scopes)
* **Type**: Boolean; only the JSON Boolean `true` takes effect
  * `true`: the desktop app blocks Claude's tools for the iOS Simulator pane
  * `false`: Claude's simulator tools follow each person's settings toggle in the desktop app, unless [another organization setting](/docs/en/desktop-ios-simulator#turn-off-simulator-access) turns them off
* **Default**: unset, so Claude's simulator tools follow each person's settings toggle unless another organization setting turns them off

```json managed-settings.json theme={null}
{
  "disableMobileSimulatorTools": true
}
```

## Privacy and telemetry

Control how long Claude Code keeps session data and what it sends. The switches that turn off usage metrics and error reports are environment variables: set `DISABLE_TELEMETRY`, `DISABLE_ERROR_REPORTING`, or `CLAUDE_CODE_DISABLE_NONESSENTIAL_TRAFFIC` in the [`env`](#env) key or in the shell. [Telemetry services](/docs/en/data-usage#telemetry-services) says what each one stops. To turn off the session survey from a settings file, use the [`feedbackSurveyRate`](#feedbacksurveyrate) key.

### `attributionProject`

Set this key so that your organization's usage reports group your Claude Code usage under a claude.ai Project. Requires Claude Code v2.1.305 or later. To report usage by Project, your organization needs a Claude Enterprise plan and must be [eligible for Project tags](https://support.claude.com/en/articles/18251257-track-spend-by-cost-code-with-project-tags).

Claude Code sends this key's Project to Anthropic only in a session that meets all of these:

* You signed in with your claude.ai account
* Claude Code uses the Anthropic API provider itself, not an LLM gateway, a [Claude apps gateway](/docs/en/claude-apps-gateway), or a custom `ANTHROPIC_BASE_URL`. It also isn't set to use Amazon Bedrock, Claude Platform on AWS, Google Cloud's Agent Platform, or Microsoft Foundry
* The session isn't a [cloud session](/docs/en/claude-code-on-the-web), which has [its own rule](#which-source-sets-the-project)
* [`CLAUDE_CODE_ATTRIBUTION_HEADER`](/docs/en/env-vars#variables) isn't set to `0`

For a Project whose address has a UUID after `/project/`, such as `https://claude.ai/project/<uuid>`, set the key to that UUID.

For a Project whose address has an ID that starts with `chan_` after `/project/`, use that ID, stopping at any question mark. Requires Claude Code v2.1.318 or later.

For a Project at `https://claude.ai/project/4b1d7e2a-9c3f-4e8a-b6d1-2f5a7c9e0b13`, add this to `~/.claude/settings.json` to use it for your own sessions by default:

```json ~/.claude/settings.json theme={null}
{
  "attributionProject": "4b1d7e2a-9c3f-4e8a-b6d1-2f5a7c9e0b13"
}
```

The next time you start an interactive session, a line at startup names the Project and the file it came from:

```text theme={null}
This session names claude.ai Project 4b1d7e2a-9c3f-4e8a-b6d1-2f5a7c9e0b13 for usage reports (~/.claude/settings.json)
```

If the line shows a UUID, check that it matches the address of a Project you can open. No startup line appears in any `claude -p` or SDK run.

* **Scope**: [`Any file`](#scopes)
* **Type**: string, a Project UUID or a Project ID, or a billing group on a Claude apps gateway
* **Default**: unset, so your usage is reported under a Project only if another [source](#which-source-sets-the-project) names one, such as your organization's default from [`attributionProjectPolicy`](#attributionprojectpolicy)

To use the key from a repository's own settings files, [trust the repository's folder](/docs/en/permissions#project-allow-rules-and-workspace-trust), or a folder above it whose trust covers it. `claude -p` and SDK runs read this key from a repository's files only if that trust is already in place, directly or through a folder above it.

#### Set the claude.ai Project for a session

To report this session's usage under a claude.ai Project, run `/project` with the Project's address or ID, such as `/project https://claude.ai/project/4b1d7e2a-9c3f-4e8a-b6d1-2f5a7c9e0b13`. Run `/project` alone to see the current Project. The Project you set applies until Claude Code restarts, unless [another source takes precedence](#which-source-sets-the-project). On v2.1.347 or later, a [background session](/docs/en/agent-view) keeps that Project across restarts. Before v2.1.347, the Project stopped applying when you moved the session to the background.

Requires Claude Code v2.1.345 or later, [feature-flag fetching](/docs/en/env-vars#features-that-need-feature-flag-fetching), and a session that meets the [requirements for sending the Project](#attributionproject). Available on Enterprise plans, depending on your organization's [data and compliance setup](https://support.claude.com/en/articles/18251257-track-spend-by-cost-code-with-project-tags).

You can save or clear a Project you set with `/project`:

* **Save it**: in the terminal, run `/project <id> --save` to keep the Project for later sessions started in the same folder. Sessions in other folders of the repository can use it too. The command's confirmation says which ones do.
* **Clear it**: run `/project clear` to stop using the Project. If you saved it, run `/project clear --save` in the same folder.

To apply a Project to a one-shot `claude -p` run or to [teammates in split panes](/docs/en/agent-teams#choose-a-display-mode), set the `CLAUDE_CODE_ATTRIBUTION_PROJECT` environment variable to the Project's ID before you start Claude Code.

#### Usage through a Claude apps gateway

Usage reports can't show Claude apps gateway usage by Project. If your administrator set `admin.billing_group_tag`, set `attributionProject` to one of your IdP groups to log your spend under that billing group. Requires v2.1.327 or later on the gateway and your machine.

The gateway gets the value even when `CLAUDE_CODE_ATTRIBUTION_HEADER` is `0`, and removes it before forwarding the request. In a gateway session, Claude Code skips the Project ID check.

#### Which source sets the Project

In a [cloud session](/docs/en/claude-code-on-the-web), Claude Code sends only the Project that Anthropic's servers assign. Sending it requires Claude Code v2.1.332 or later in the session's environment. If the session doesn't meet the [sign-in, Anthropic API, or `CLAUDE_CODE_ATTRIBUTION_HEADER` requirement](#attributionproject), Claude Code might not send a Project.

In other sessions, when more than one place names a Project, Claude Code sends the first of these with a valid value:

1. For a [Remote Control](/docs/en/remote-control) session running a claude.ai [Project's thread](/docs/en/claude-projects#run-a-thread-on-your-own-computer), the Project that Anthropic's servers assign
2. The [`CLAUDE_CODE_ATTRIBUTION_PROJECT`](/docs/en/env-vars#variables) environment variable
3. A Project you set with [`/project`](#set-the-claude-ai-project-for-a-session), unless your administrator set `attributionProject` in managed settings
4. The highest-precedence [settings file](/docs/en/settings#settings-precedence) that sets `attributionProject`. If that value isn't a valid Project ID, Claude Code skips the lower files and goes to the organization default.
5. Your organization's default from `attributionProjectPolicy`

If you start Claude Code in a subfolder of your Git checkout, a Project set in that subfolder's `.claude/settings.json` takes precedence over any set in the checkout's root folder. If the subfolder sets none, Claude Code can use one from `.claude/settings.json` in the folders above, up to that root folder, unlike with other keys. Requires Claude Code v2.1.339 or later.

On Linux and macOS, Claude Code skips the repository's settings files above the subfolder you started in if another operating system account owns the repository.

#### Fix startup line problems in an interactive session

Use the following fixes when the startup line shows a warning or doesn't appear:

* **The line also says `ignored the invalid`**: the value it names isn't valid, so Claude Code used the next source in [the order of sources](#which-source-sets-the-project). Correct that value.
* **The line starts with `No claude.ai Project for usage reports`**: the value it names isn't a Project UUID or Project ID. Copy the ID from the Project's address again, the part after `/project/` and before any question mark. If the line says to ask your administrator, ask them to correct the value in managed settings or the organization default.
* **No line appears**: the session can't send a Project, or nothing names one. Check your Claude Code version and the [requirements for sending the Project](#attributionproject), then check that one of the [sources](#which-source-sets-the-project) holds a value that isn't empty.

### `attributionProjectPolicy`

Set your organization's default Project for usage reports. Claude Code sends the default under the same conditions as [`attributionProject`](#attributionproject), unless an [earlier source](#which-source-sets-the-project) has a valid value. Requires Claude Code v2.1.305 or later.

* **Scope**: [`Managed`](#scopes). Claude Code ignores the key in user, project, and local settings and in `--settings`. On Windows, Claude Code also ignores the key in the user-writable HKCU registry.
* **Type**: object with one field:
  * `default`: string, the Project's UUID or ID
* **Default**: none

```json managed-settings.json theme={null}
{
  "attributionProjectPolicy": {
    "default": "0189c4f2-7d3a-7b1e-9c5d-2f6a8b0e1d34"
  }
}
```

Usage by Project is [self-reported](https://support.claude.com/en/articles/18251257-track-spend-by-cost-code-with-project-tags#h_b16fc7dd98): developers can choose the Project, and Anthropic doesn't check that their work belongs to it. If Claude Code sends a Project that someone can't open in claude.ai, their usage might be reported with no Project.

To stop developers from choosing a different Project with their settings files or `--settings`, set `attributionProject` in managed settings. They can still choose one by setting [`CLAUDE_CODE_ATTRIBUTION_PROJECT`](/docs/en/env-vars#variables) before they start Claude Code.

### `cleanupPeriodDays`

Set how many days Claude Code keeps [session transcripts and other application data](/docs/en/claude-directory#cleaned-up-automatically) before deleting them. Claude Code deletes them in a background sweep that it [sometimes delays or skips](/docs/en/monitoring-usage#retention-sweep-event), so files can outlast this period. The sweep deletes transcripts without showing a message, and a deleted session no longer appears in the [`/resume`](/docs/en/sessions#resume-a-session) picker.

By default, Claude Code keeps transcripts of sessions you started or last continued in Claude Desktop or Cowork past this period, whatever you set for this key outside managed settings. This period [still applies to them in some cases](/docs/en/claude-directory#cleaned-up-automatically), such as under the HIPAA configuration.

* **Scope**: [`Any file`](#scopes)
* **Type**: number of days, a whole number, minimum `1`
* **Default**: `30`

```json settings.json theme={null}
{
  "cleanupPeriodDays": 20
}
```

Setting `0` fails validation, so pick a large value such as `3650` for long retention. To stop Claude Code from writing transcripts at all, see [Plaintext storage](/docs/en/claude-directory#plaintext-storage).

### `desktopSessionCleanupPeriodDays`

Set an age limit in days for the transcripts of sessions you started or last continued in Claude Desktop's Code tab. By default, Claude Code [keeps those transcripts at any age](/docs/en/claude-directory#code-tab-transcript-retention), except in cases such as when you delete a session in Claude Desktop. For the limit to cover sessions that the Code tab still lists, you need Claude Desktop v4.16336.0 or later.

Claude Code deletes each transcript once its modification time is older than both this limit and [`cleanupPeriodDays`](#cleanupperioddays). With `cleanupPeriodDays` at its default of 30, a value of `7` still keeps transcripts for 30 days. For the cases where the `cleanupPeriodDays` setting applies instead, see [Code tab transcript retention](/docs/en/claude-directory#code-tab-transcript-retention). For Cowork, see [Cowork transcript retention](/docs/en/claude-directory#cowork-transcript-retention).

* **Scope**: [`User or managed`](#scopes)
* **Type**: number of days, a whole number, minimum `0`
* **Default**: `0`, which sets no age limit

```json settings.json theme={null}
{
  "desktopSessionCleanupPeriodDays": 90
}
```

From the day the limit takes effect, transcripts of old sessions that the Code tab already lists can stay for up to that limit or `cleanupPeriodDays`, whichever is longer.

### `feedbackDrafts`

> [!WARNING]
>
> Removed on December 7, 2026, together with [Claude-drafted feedback](/docs/en/tools-reference#sendfeedback-tool-behavior).

### `feedbackSurveyRate`

Set the probability that the [session quality survey](/docs/en/data-usage#session-quality-surveys) appears when a session is eligible for it. Set `0` to keep the survey from appearing.

* **Scope**: [`Any file`](#scopes)
* **Type**: number between `0` and `1`
* **Default**: unset, so Claude Code uses the rate Anthropic sets remotely, or its built-in rate of `0.005` on Amazon Bedrock, Google Cloud's Agent Platform, and Microsoft Foundry, which don't receive remote configuration
* **Per-session overrides**: [`CLAUDE_CODE_DISABLE_FEEDBACK_SURVEY`](/docs/en/env-vars) set to `1` turns the survey off for one session whatever rate this key sets

```json settings.json theme={null}
{
  "feedbackSurveyRate": 0.05
}
```

The same rate applies to the survey in the VS Code extension.

### `skipWebFetchPreflight`

Skip the [WebFetch domain safety check](/docs/en/data-usage#webfetch-domain-safety-check), which sends each requested hostname to `api.anthropic.com` before fetching. Set `true` in environments that block traffic to Anthropic, such as Amazon Bedrock, Google Cloud's Agent Platform, or Microsoft Foundry deployments with restrictive egress.

* **Scope**: [`Any file`](#scopes)
* **Type**: Boolean
  * `true`: Claude Code skips the WebFetch domain safety check
  * `false`: the check runs
* **Default**: unset, so the check runs

```json settings.json theme={null}
{
  "skipWebFetchPreflight": true
}
```

With the check skipped, WebFetch attempts any URL without consulting the blocklist, so pair it with [`WebFetch` permission rules](/docs/en/permissions#webfetch) if you need to restrict which domains WebFetch can fetch.

## Enterprise and managed settings

Keys an organization uses to compute, refresh, and combine managed settings. See [Deploy managed settings](/docs/en/managed-settings).

### `disableSideloadFlags`

Reject the `--plugin-dir`, `--plugin-url`, `--agents`, and `--mcp-config` CLI flags at startup, which users could otherwise pass to bypass the [plugin marketplace allowlist](#strictknownmarketplaces) for a single run. Requires Claude Code v2.1.193 or later.

* **Scope**: [`Managed`](#scopes)
* **Type**: Boolean
  * `true`: Claude Code rejects those flags at startup and exits with an error naming them, except as the [`allowedMcpConfigFlagServers`](#allowedmcpconfigflagservers) setting allows. In [cloud sessions](/docs/en/claude-code-on-the-web), Claude Code instead starts the session and ignores server-delivered `--mcp-config` entries, with exceptions such as in-process `type: "sdk"` entries and a [Claude Tag](/docs/en/claude-tag) session's Slack tools. On v2.1.301 or later, [a self-hosted runner's repository tools](/docs/en/self-hosted-environments-configuration#turn-off-built-in-session-tools) stay too
  * `false`: Claude Code accepts those flags
* **Default**: `false`

```json managed-settings.json theme={null}
{
  "disableSideloadFlags": true
}
```

Claude Code still accepts a `--mcp-config` whose servers are all in-process `type: "sdk"` entries, so the VS Code extension keeps working. Users can still add servers with `claude mcp add` or a `.mcp.json` file; for per-server control, set [`allowedMcpServers`](/docs/en/managed-mcp) as well. Requires Claude Code v2.1.193 or later.

To let an app such as Xcode start Claude Code, list the app's MCP server in the [`allowedMcpConfigFlagServers`](#allowedmcpconfigflagservers) setting.

`disableSideloadFlags` also rejects plugin folders from these sources:

* **The [`CLAUDE_CODE_PLUGIN_DIRS`](/docs/en/env-vars#variables) environment variable**: when the variable names a plugin folder, Claude Code exits at startup with an error that names the variable and says to unset it. Requires Claude Code v2.1.280 or later
* **The Agent SDK [`addPlugins`](/docs/en/agent-sdk/typescript#load-more-plugin-folders-with-addplugins) option**: when an application passes plugin folders to `reloadPlugins()` in `addPlugins`, that call fails with an error. The session keeps running with the plugins it already had. Requires Claude Code v2.1.301 or later

In cloud sessions, Claude Code also ignores server-delivered mid-session MCP updates, the path behind cloud session configuration and SDK `setMcpServers()` calls that reach those sessions. The entries that stay at startup stay exempt there too. Before v2.1.268, both this drop and the startup drop also removed a Claude Tag session's Slack tools. Before v2.1.239, a server-delivered `--mcp-config` blocked a cloud session from starting.

The desktop app manages some plugins itself, including plugins synced from claude.ai and plugins your organization deploys through the app. If you deploy this key to a device through MDM, OS-level policy, or a managed settings file, the desktop app doesn't pass those plugins to the following sessions on that device:

* **[Code sessions on the user's machine](/docs/en/desktop#environment-configuration)**: they also start without the skills enabled for the user's claude.ai account. Plugins that Claude Code installs from marketplaces in your managed settings still load. In [Claude Desktop on 3P](https://claude.com/docs/third-party/claude-desktop/overview), MCP servers from plugins you deploy to the device's `org-plugins` directory stay available too, because the desktop app connects to them itself. Before Claude Desktop v1.37937.0, these sessions failed at startup instead.
* **[Cowork sessions on the user's machine](/docs/en/managed-settings#where-and-when-a-policy-applies)**: the skills inside those plugins and the skills enabled for the user's claude.ai account stay available. In [Claude Desktop on 3P](https://claude.com/docs/third-party/claude-desktop/overview), MCP servers from plugins you deploy to the device's `org-plugins` directory stay available too, because the desktop app connects to them itself. Before Claude Desktop v1.44121.0, these sessions failed at startup instead.

### `disableWindowsBashCommandSplit`

On Windows, stop Claude Code from splitting a long [Bash command](/docs/en/tools-reference#bash-tool-behavior) into multiple arguments on the Git Bash command line. Set this key to `true` if your endpoint security tools match text in process command lines. A security tool can miss text in a split command, such as text that spans two arguments. Requires Claude Code v2.1.319 or later.

* **Scope**: [`Managed`](#scopes)
* **Type**: Boolean
  * `true`: Claude Code passes a long command as a single argument, where it can be truncated
  * `false`: the key doesn't stop the split. When Claude Code splits a long command, Git Bash reassembles it before running it.
* **Default**: `false`

```json managed-settings.json theme={null}
{
  "disableWindowsBashCommandSplit": true
}
```

Without the split, Bash commands of about 7,000 characters or more can be truncated, as can shorter commands with many quotes.

A truncated command usually fails with a syntax error in the Bash tool's output, such as `unexpected EOF while looking for matching`. If a long command fails with a syntax error, have the developer ask Claude to break it into shorter commands.

### `forceRemoteSettingsRefresh`

Block CLI startup until Claude Code has freshly fetched [server-managed settings](/docs/en/server-managed-settings). If the fetch fails, Claude Code exits instead of continuing with cached or no settings.

When you leave the key unset, developers might start a session [before the fetch succeeds](/docs/en/server-managed-settings#fetch-and-caching-behavior). A Cloud gateway session waits, and exits if the gateway can't be reached.

* **Scope**: [`Managed`](#scopes). Claude Code honors a `true` from any admin-controlled managed source, even one that isn't the highest-priority source.
* **Type**: Boolean
  * `true`: Claude Code blocks startup until it has freshly fetched server-managed settings, and exits if the fetch fails
  * `false`: developers might start a session before the fetch succeeds
* **Default**: `false`

To apply the block the first time a developer starts Claude Code, before any server-managed settings arrive, set the key in an MDM profile or the managed settings file:

```json managed-settings.json theme={null}
{
  "forceRemoteSettingsRefresh": true
}
```

A session that [doesn't fetch server-managed settings](/docs/en/server-managed-settings#platform-availability) starts without waiting. The `claude auth` subcommands are exempt, so users can re-authenticate when expired credentials are why the fetch fails. See [Enforce fail-closed startup](/docs/en/server-managed-settings#enforce-fail-closed-startup).

### `managedSourcesBehavior`

Choose whether Claude Code applies one [managed source](/docs/en/managed-settings#how-claude-code-combines-managed-sources) or combines every admin source that your organization delivers. Requires Claude Code v2.1.242 or later.

With `"merge"`, Claude Code adds entries from a lower source, such as `permissions.allow` rules, to the policy. Set it only when developers can't create or edit an MDM policy or managed settings file on their machines.

* **Scope**: [`Managed`](#scopes). Claude Code reads this key from the source it [would select under `"first-wins"`](/docs/en/managed-settings#how-claude-code-combines-managed-sources), or from a higher-ranked source that sets the key.
* **Type**: string, one of:
  * `"first-wins"`: the source that Claude Code [selects](/docs/en/managed-settings#how-claude-code-combines-managed-sources) supplies the policy, and lower sources contribute only the [keys Claude Code reads from every admin source](/docs/en/managed-settings#keys-read-from-every-admin-source)
  * `"merge"`: every admin source you deliver contributes its keys, combined by the rules below
* **Default**: `"first-wins"`

To turn on merging, set the key in the highest-priority source you deploy:

```json theme={null}
{
  "managedSourcesBehavior": "merge"
}
```

For a machine that doesn't receive server-managed settings, set the key in its MDM profile too.

This table shows how Claude Code combines keys under `"merge"`. The restriction allowlist row lists every key it covers, and the other rows give examples:

| Kind of key | How Claude Code combines it | Keys |
| :- | :- | :- |
| Lists | Combines entries from every source | [`permissions.allow`](#permissions-allow), [`sandbox.network.allowedDomains`](#sandbox-network-alloweddomains), and other list keys |
| Locks | Applies the strictest value any source sets. When no source sets a strict value, applies a looser value only from the highest source | [`allowManagedPermissionRulesOnly`](#allowmanagedpermissionrulesonly), [`permissions.disableBypassPermissionsMode`](#permissions-disablebypasspermissionsmode), [`availableModelsMatch`](#availablemodelsmatch), [`crossSessionInbound`](#crosssessioninbound), and other boolean or enum locks |
| Restriction allowlists | Takes the list whole from the highest source that sets it, without adding entries from lower sources | [`availableModels`](#availablemodels), [`allowedMcpServers`](#allowedmcpservers), [`allowedProviders`](#allowedproviders), [`strictKnownMarketplaces`](#strictknownmarketplaces), [`allowedChannelPlugins`](#allowedchannelplugins), and the [`fallbackModel`](#fallbackmodel) chain |
| Values taken whole | Takes the value whole from the highest source that sets it, without combining entries or fields from lower sources | [`sandbox.credentials.awsPairs`](#sandbox-credentials-awspairs), [`sandbox.ripgrep`](#sandbox-ripgrep) |
| Provided MCP servers | Combines the server names from every source. When two sources set the same name, applies the higher source's whole entry | [`managedMcpServers`](#managedmcpservers) |
| Read from the selected source only | Reads the key only from the source that Claude Code [would select under `"first-wins"`](/docs/en/managed-settings#how-claude-code-combines-managed-sources), so a lower source's value is ignored even when the selected source sets none | [`apiKeyHelper`](#apikeyhelper), [`awsAuthRefresh`](#awsauthrefresh), [`awsCredentialExport`](#awscredentialexport), [`gcpAuthRefresh`](#gcpauthrefresh), [`otelHeadersHelper`](#otelheadershelper), `proxyAuthHelper`, [`parentSettingsBehavior`](#parentsettingsbehavior), [`modelPicker`](#modelpicker), [`policyHelper`](#policyhelper), [`permissions.defaultMode`](#permissions-defaultmode), `customHeadersHelper`. The [`customHeadersHelper` Scope note](#customheadershelper) gives an exception for a command set in the same source as `forceLoginGatewayUrl`. |
| `env` | [Merges per variable across admin sources](/docs/en/managed-settings#keys-read-from-every-admin-source), under both `"first-wins"` and `"merge"` | [`env`](#env) |
| Other strings, numbers, and Booleans | Takes the value from the highest source that sets it | [`cleanupPeriodDays`](#cleanupperioddays), [`model`](#model) |

Taking `sandbox.credentials.awsPairs` and `sandbox.ripgrep` whole requires Claude Code v2.1.257 or later.

A few keys add a condition that the table doesn't show:

* **[`modelOverrides`](#modeloverrides)**: pairs with `availableModels`. Claude Code takes `modelOverrides` from the highest source that sets it, unless a higher source sets `availableModels` without `modelOverrides`. In that case it ignores `modelOverrides` from every source.
* **Login keys**, such as [`forceLoginOrgUUID`](#forceloginorguuid) and [`forceLoginGatewayUrl`](#forcelogingatewayurl): see [Which managed source supplies login keys](/docs/en/managed-settings#which-managed-source-supplies-login-keys).
* **[`enforceAnthropicSignIn`](#enforceanthropicsignin), [`allowedAdminConsoleOrgUUIDs`](#allowedadminconsoleorguuids), [`allowedMcpConfigFlagServers`](#allowedmcpconfigflagservers), and [`allowNestedModelAccessUnderForceLogin`](#allownestedmodelaccessunderforcelogin)**: each entry's Scope note says which sources supply the key.
* **[`allowedProviders`](#allowedproviders)**: after the table's rule, the machine's own list still limits the result, as its entry's Scope note states.

To confirm which sources combined on a machine, run `/status` and [read the `Setting sources` line](/docs/en/managed-settings#read-the-source-in-/status).

### `parentSettingsBehavior`

Choose whether Claude Code applies managed settings supplied by an embedding host process, such as the Agent SDK or an IDE extension, when an admin-deployed managed tier is also present. Set `"merge"` when a host needs to pass its own restrictions to the sessions it launches, for example Claude Desktop delivering a gateway's egress allowlist.

* **Scope**: [`Managed`](#scopes). Claude Code reads this key from the admin source that it [selects by rank](/docs/en/managed-settings#how-claude-code-combines-managed-sources).
* **Type**: string, one of:
  * `"first-wins"`: Claude Code can ignore the host-supplied settings when an admin source supplies the policy
  * `"merge"`: Claude Code applies the host-supplied settings under the admin tier through a filter that keeps restrictive keys. Unless you [set the `allowManaged*Only` locks](/docs/en/claude-apps-gateway#restrict-parent-settings), permission allow rules and sandbox allowlists pass too
* **Default**: `"first-wins"`. In a Claude Desktop Code tab session where [a gateway's `code` settings apply](/docs/en/claude-apps-gateway-config#apply-code-settings-in-the-code-tab), the default is `"merge"`.

```json managed-settings.json theme={null}
{
  "parentSettingsBehavior": "merge"
}
```

This key has no effect when no admin-deployed managed tier exists: the host's settings then apply as the only managed tier, still filtered.

### `policyHelper`

Run an executable you deploy that computes managed settings at startup, so you can derive policy from device posture, identity, or a remote service instead of a static file. Claude Code runs the helper before it accepts the first prompt and treats the settings it emits as the managed settings for the session.

* **Scope**: [`Managed`](#scopes). Read from the macOS plist, the Windows HKLM registry, or the managed settings file. Claude Code reads the key from the managed source it [would select under `"first-wins"`](/docs/en/managed-settings#how-claude-code-combines-managed-sources) and runs the helper only when that source is one of those three.
* **Type**: object with `path`, `timeoutMs`, and `refreshIntervalMs`
* **Default**: unset, so no helper runs

When server-managed settings deliver the policy at launch, they take precedence over the helper's source and the helper doesn't run.

If a later settings fetch reports the server-managed settings removed, Claude Code runs the helper at that point rather than waiting for the next launch. Its output governs the rest of the session, and a run that fails ends the session with the same message as a [failed startup run](#helper-failures).

This example runs the helper with a 5-second timeout and re-runs it every five minutes:

```json managed-settings.json theme={null}
{
  "policyHelper": {
    "path": "/usr/local/bin/claude-policy",
    "timeoutMs": 5000,
    "refreshIntervalMs": 300000
  }
}
```

#### Write the helper output

Claude Code runs the helper with no arguments, sets `CLAUDE_CODE_VERSION` in its environment, and reads a JSON envelope from stdout, capped at 1 MiB.

Put the settings under a `managedSettings` key. A bare settings object with no `managedSettings` key parses with `managedSettings` undefined and applies nothing, and Claude Code reports no error:

```json theme={null}
{
  "managedSettings": {
    "permissions": { "deny": ["Read(//etc/secrets/**)"] }
  }
}
```

When the helper emits `managedSettings`, that object becomes the managed settings source for the run. Claude Code reads the [cross-source keys](/docs/en/managed-settings#keys-read-from-every-admin-source) from it and doesn't merge [parent settings](/docs/en/managed-settings#parent-settings-from-embedding-hosts). It ignores the MDM, file, and HKCU sources, apart from keys such as these:

* **[`forceRemoteSettingsRefresh`](#forceremotesettingsrefresh)**: the startup check runs before the helper and reads any admin source
* **[`enforceAnthropicSignIn`](#enforceanthropicsignin)**: Claude Code reads it from the MDM policy or managed settings file
* **[`inferenceIdpOidc`](#inferenceidpoidc)**: Claude Code reads it, and the gateway address that goes with it, from the MDM policy or managed settings file that names the helper

A helper that exits `0` with an envelope that omits `managedSettings` contributes no managed settings, and the other sources apply as usual.

#### Keys that only Claude Desktop uses

Claude Desktop reads the keys that only it uses, such as [`sshHostAllowlist`](#sshhostallowlist) and [`disableDesktopLocalSessions`](#disabledesktoplocalsessions), without running the helper, so it treats a key that only the helper emits as unset. Set those keys in the MDM policy or managed settings file that names the helper.

#### Helper failures

A helper run fails when:

* `path` breaks the rules in [`policyHelper.path`](#policyhelper-path).
* No regular file is at `path`. Claude Code checks for the file before starting the helper, within the same `timeoutMs` budget, so an unresponsive network mount can cause the run to fail.
* The helper exits non-zero, is still running when `timeoutMs` elapses, or doesn't start at all, for example because it isn't executable.
* The helper writes more than 1 MiB to stdout or to stderr.
* stdout isn't a single JSON object, or its `managedSettings` has a [schema violation Claude Code can't repair](/docs/en/managed-settings#find-entries-claude-code-dropped).

When the startup run fails, Claude Code prints the reason and refuses to start. After a non-zero exit, the reason includes the helper's stderr, or its stdout when stderr is empty. After a timeout, the reason names the `timeoutMs` limit and includes none of the helper's output. The refusal covers interactive sessions, `claude -p`, Agent SDK sessions, [background sessions](/docs/en/agent-view), and most subcommands.

The refusal is deliberate, so a helper that needs outage resilience should serve from its own cache and exit `0`.

When a background refresh fails, Claude Code keeps the last successful policy in effect, and `/status` shows the failing refresh with its reason until a refresh succeeds. Each refresh runs under the same `timeoutMs` and failure rules as the startup run.

With `--debug`, Claude Code writes the helper's stderr from every run to the [debug log](/docs/en/debug-your-config).

Claude Code reports an invalid `policyHelper` value as a [dropped entry](/docs/en/managed-settings#find-entries-claude-code-dropped) and starts the session on the remaining managed settings without running a helper. Invalid values include a bare path string and a `timeoutMs` below [its minimum](#policyhelper-timeoutms).

To turn a helper off, remove the key from the source that sets it.

### `policyHelper.path`

Name the helper executable Claude Code runs. For what happens when the path breaks the rules below, see [Helper failures](#helper-failures).

* **Scope**: [`Managed`](#scopes). Read from the macOS plist, the Windows HKLM registry, or the managed settings file, wherever [`policyHelper`](#policyhelper) is read.
* **Type**: string, an absolute path in normalized form, without `.` or `..` segments; on Windows, a drive-letter or UNC path that ends in `.exe`
* **Default**: none; required when `policyHelper` is set

```json managed-settings.json theme={null}
{
  "policyHelper": {
    "path": "/usr/local/bin/claude-policy"
  }
}
```

### `policyHelper.timeoutMs`

Set how long Claude Code waits for the helper before treating the run as failed. A timed-out run fails the same way as a non-zero exit, so at startup Claude Code refuses to start.

* **Scope**: [`Managed`](#scopes). Read from the macOS plist, the Windows HKLM registry, or the managed settings file, wherever [`policyHelper`](#policyhelper) is read.
* **Type**: integer, milliseconds, minimum `1000`
* **Default**: `10000`

```json managed-settings.json theme={null}
{
  "policyHelper": {
    "path": "/usr/local/bin/claude-policy",
    "timeoutMs": 5000
  }
}
```

### `policyHelper.refreshIntervalMs`

Have Claude Code re-run the helper in the background on an interval so policy changes reach a running session. When a refresh succeeds, its output replaces the previous managed settings without a restart; when a refresh fails, Claude Code keeps the policy it already has.

* **Scope**: [`Managed`](#scopes). Read from the macOS plist, the Windows HKLM registry, or the managed settings file, wherever [`policyHelper`](#policyhelper) is read.
* **Type**: integer, milliseconds: `0` to disable refresh, otherwise at least `60000`
* **Default**: unset, so Claude Code runs the helper once at startup

This example re-runs the helper every five minutes:

```json managed-settings.json theme={null}
{
  "policyHelper": {
    "path": "/usr/local/bin/claude-policy",
    "refreshIntervalMs": 300000
  }
}
```

### `wslInheritsWindowsSettings`

Have Claude Code on WSL read managed settings from the Windows policy chain, with HKLM and the Windows managed settings file taking priority over `/etc/claude-code` and HKCU below it. Claude Code honors this key only when set in the HKLM registry key or in a managed settings file or drop-in under `C:\Program Files\ClaudeCode\`. Both require Windows admin to write.

* **Scope**: [`Managed`](#scopes). In an admin-controlled Windows source.
* **Type**: Boolean
  * `true`: Claude Code on WSL reads managed settings from the Windows policy chain. It reads the `/etc/claude-code/managed-settings.json` file and the files in `/etc/claude-code/managed-settings.d/` only when [no Windows admin document is present](/docs/en/managed-settings#present-admin-documents)
  * `false`: WSL reads only `/etc/claude-code`
* **Default**: `false`, so WSL reads only `/etc/claude-code`

```json managed-settings.json theme={null}
{
  "wslInheritsWindowsSettings": true
}
```

Once an admin source turns the chain on, HKCU policy joins it on WSL only when HKCU also sets the key to `true`. A Windows source that contains only this key, set to `true` or `false`, doesn't count as a policy source, so a lower-priority source still supplies the policy. This key has no effect on native Windows.

Claude Code reads `true` and `false` with or without quotes and reads `null` as removing the key. Requires Claude Code v2.1.282 or later. On those versions, Claude Code also skips `/etc/claude-code` in these cases:

* **An admin-controlled Windows source sets this key to a value other than `true`, `false`, or `null`**: it counts as a [present admin document](/docs/en/managed-settings#present-admin-documents) with the chain turned on. Claude Code skips HKCU too, and a startup warning names the key.
* **A managed settings file under `C:\Program Files\ClaudeCode\` exists but can't be read, or the HKLM value is too large to read**: the skip applies with the chain on or off.

## Global config settings

Save these keys in `~/.claude.json`, not in a settings file. Claude Code ignores them anywhere else. Claude Code and `/config` write most of them for you, and you can also edit them by hand.

### `autoConnectIde`

Connect to a running IDE automatically when you start Claude Code from an external terminal. Appears in `/config` as **Auto-connect to IDE (external terminal)** when you run Claude Code outside a VS Code or JetBrains terminal.

* **Scope**: [`Global config`](#scopes)
* **Type**: Boolean
  * `true`: Claude Code connects to a running IDE automatically when you start it from an external terminal
  * `false`: Claude Code doesn't connect automatically from an external terminal; inside a VS Code or JetBrains terminal, or with `--ide`, it still connects
* **Default**: `false`
* **Per-session overrides**: [`CLAUDE_CODE_AUTO_CONNECT_IDE`](/docs/en/env-vars) takes precedence over this key for one session, in either direction

```json ~/.claude.json theme={null}
{
  "autoConnectIde": true
}
```

Claude Code ignores this key in `settings.json`.

### `autoInstallIdeExtension`

Let [`/ide`](/docs/en/commands#all-commands) install the Claude Code IDE extension in a running VS Code, Cursor, or Devin Desktop when you run the command from an external terminal. Claude Code doesn't install or update the extension when you start `claude`. Before v2.1.318, Claude Code installs or updates the extension when you start `claude` in one of those editors' terminals, unless this key is `false`.

Appears in `/config` as **Auto-install IDE extension** when you run Claude Code inside a VS Code or JetBrains terminal.

* **Scope**: [`Global config`](#scopes)
* **Type**: Boolean
  * `true`: `/ide` installs the extension
  * `false`: `/ide` doesn't install the extension
* **Default**: `true`
* **Per-session overrides**: [`CLAUDE_CODE_IDE_SKIP_AUTO_INSTALL`](/docs/en/env-vars) set to `1` skips the install for one session even when this key is `true`

```json ~/.claude.json theme={null}
{
  "autoInstallIdeExtension": false
}
```

Claude Code ignores this key in `settings.json`.

### `claudeInChromeDefaultEnabled`

Start every interactive CLI session with [Chrome integration](/docs/en/chrome) on, without passing `--chrome` each time. If you run [`claude remote-control`](/docs/en/remote-control#start-a-remote-control-session), a session it starts for one of your [project](/docs/en/claude-projects) threads follows this key too, except in `bypassPermissions` mode. With Claude Code v2.1.287 or later, this key also applies to sessions in the [VS Code extension](/docs/en/vs-code-guide#automate-browser-tasks-with-chrome): see [Enable Chrome by default](/docs/en/chrome#enable-chrome-by-default).

You set this key when you turn Chrome on by default from `/chrome` or answer the ["Claude in Chrome extension detected" dialog](/docs/en/chrome#answer-the-startup-dialog). Appears in `/config` as **Claude in Chrome enabled by default**.

* **Scope**: [`Global config`](#scopes)
* **Type**: Boolean
  * `true`: Claude Code turns on Chrome integration when an interactive CLI session starts, as it does when you pass `--chrome`. In the VS Code extension, sessions connect to the browser as they start
  * `false`: interactive CLI sessions start with Chrome integration off, and Claude Code stops [offering to set it up](/docs/en/chrome#install-the-extension-when-claude-asks). Pass `--chrome` to turn it on for one interactive session. In the VS Code extension, a session connects when you type `@browser`, as when the key is unset
* **Default**: unset, so Chrome integration is off and Claude Code can still offer to set it up
* **Per-session overrides**: `--chrome` and [`--no-chrome`](/docs/en/cli-reference#cli-flags) take precedence over this key for one interactive session

```json ~/.claude.json theme={null}
{
  "claudeInChromeDefaultEnabled": true
}
```

Claude Code ignores this key in `settings.json`.

### `copyFullResponse`

Make [`/copy`](/docs/en/commands#all-commands) copy the full response every time, without showing the picker. Selecting **Always copy full response** in that picker sets this key to `true`. Appears in `/config` as **Skip the /copy picker**.

* **Scope**: [`Global config`](#scopes)
* **Type**: Boolean
  * `true`: `/copy` copies the full response without showing the picker
  * `false`: when the response contains code blocks or blockquotes, `/copy` shows a picker where you choose one block or the full response
* **Default**: `false`

```json ~/.claude.json theme={null}
{
  "copyFullResponse": true
}
```

Claude Code ignores this key in `settings.json`.

### `copyOnSelect`

Copy text to your clipboard automatically when you finish selecting it with the mouse in [fullscreen rendering](/docs/en/fullscreen#use-the-mouse) or [agent view](/docs/en/agent-view). Appears in `/config` as **Copy on select** while fullscreen rendering is on.

* **Scope**: [`Global config`](#scopes)
* **Type**: Boolean
  * `true`: Claude Code copies text to your clipboard when you finish selecting it
  * `false`: selecting text leaves your clipboard unchanged, and you [copy the selection with a keyboard shortcut](/docs/en/fullscreen#use-the-mouse) instead
* **Default**: `true`

```json ~/.claude.json theme={null}
{
  "copyOnSelect": false
}
```

Claude Code ignores this key in `settings.json`.

### `defaultToAgentsView`

Open [agent view](/docs/en/agent-view) instead of a new conversation when you run `claude` with no arguments. Appears in `/config` as **Open agents view by default** unless agent view is [turned off](#disableagentview).

* **Scope**: [`Global config`](#scopes)
* **Type**: Boolean
  * `true`: `claude` with no arguments opens agent view, unless agent view is [turned off](#disableagentview)
  * `false`: `claude` with no arguments starts a new conversation
* **Default**: `false`

```json ~/.claude.json theme={null}
{
  "defaultToAgentsView": true
}
```

Claude Code ignores this key in `settings.json`.

### `diffTool`

Choose where Claude Code shows the diff of an `Edit` or `Write` change that it asks you to approve when a [VS Code](/docs/en/vs-code) or [JetBrains](/docs/en/jetbrains#features) IDE is connected. Appears in `/config` as **Diff tool** only while Claude Code is connected to a VS Code or JetBrains IDE.

* **Scope**: [`Global config`](#scopes)
* **Type**: string, one of:
  * `"auto"`: Claude Code opens a diff awaiting your approval in a connected VS Code or JetBrains IDE's diff viewer
  * `"terminal"`: Claude Code keeps the diff in the terminal
* **Default**: `"auto"`

```json ~/.claude.json theme={null}
{
  "diffTool": "terminal"
}
```

Claude Code ignores this key in `settings.json`.

### `externalEditorContext`

When you press `Ctrl+G`, Claude Code opens the prompt you're typing in your [external editor](/docs/en/interactive-mode#general-controls). With this key on, the editor buffer starts with Claude's previous response as `#` comment lines, so you can read it while you write, and Claude Code strips those lines when you save. Appears in `/config` as **Show last response in external editor**.

* **Scope**: [`Global config`](#scopes)
* **Type**: Boolean
  * `true`: the editor buffer starts with Claude's previous response as `#` comment lines, which Claude Code strips when you save
  * `false`: the editor buffer opens with only your prompt
* **Default**: `false`

```json ~/.claude.json theme={null}
{
  "externalEditorContext": true
}
```

With it on, the buffer Claude Code opens looks like this, and only the text below the marker line is sent as your prompt:

```text theme={null}
# ─── Claude's last response (for reference; removed on save) ───
# I added the retry loop to fetchUser in src/api.ts and a test
# for the timeout case. Want me to wire the same retry into
# fetchOrders?
# ─── Write your reply below this line ──────────────────────────

Yes, and cap it at three attempts.
```

Claude Code keeps the last 50 lines of the response and marks the cut with `# … (earlier output truncated)`.

Claude Code ignores this key in `settings.json`.

### `leftArrowOpensAgents`

Press `←` on an empty prompt to [background the session and open agent view](/docs/en/agent-view#switch-sessions-without-leaving-the-terminal). Set this key to `false` to turn the shortcut off. Appears in `/config` as **← opens agents** when agent view is available.

* **Scope**: [`Global config`](#scopes)
* **Type**: Boolean
  * `true`: pressing `←` on an empty prompt in a session you started in the terminal backgrounds it and opens agent view
  * `false`: Claude Code turns the shortcut off; in a session you [attached to from agent view](/docs/en/agent-view#attach-to-a-session), `←` on an empty prompt still detaches
* **Default**: `true`

```json ~/.claude.json theme={null}
{
  "leftArrowOpensAgents": false
}
```

Claude Code ignores this key in `settings.json`.

### `permissionExplainerEnabled`

> [!WARNING]
>
> Removed in v2.1.257, together with the `Ctrl+E` command explanation on Bash and PowerShell permission prompts. Setting it has no effect on current versions.

Through v2.1.256, you could press `Ctrl+E` on a Bash or PowerShell permission prompt to see a model-generated explanation of the command, and set this key to `false` to turn that shortcut off.

* **Scope**: [`Global config`](#scopes). On v2.1.256 and earlier.
* **Type**: Boolean
* **Default**: `true`

### `prStatusFooterEnabled`

Show a badge in the prompt footer for the current branch's open pull request or merge request, with a colored underline that shows its [status](/docs/en/interactive-mode#pr-review-status). Appears in `/config` as **Show PR status footer**.

* **Scope**: [`Global config`](#scopes)
* **Type**: Boolean
  * `true`: the footer shows the badge under the conditions in [PR review status](/docs/en/interactive-mode#pr-review-status)
  * `false`: Claude Code skips the footer's pull request and merge request check and doesn't show that badge. A session you [attached to from agent view](/docs/en/agent-view#attach-to-a-session) can still show a plain link to a pull request [linked to it](/docs/en/agent-view#pull-request-status)
* **Default**: `true`

```json ~/.claude.json theme={null}
{
  "prStatusFooterEnabled": false
}
```

Claude Code ignores this key in `settings.json`.

### `showNotificationPreviews`

Choose whether [desktop notifications from your terminal](/docs/en/terminal-config#get-a-terminal-bell-or-notification) preview the conversation. Previews are rolling out gradually. When the rollout reaches you, `/config` lists the **Show previews in local notifications** row. Requires Claude Code v2.1.348 or later.

* **Scope**: [`Global config`](#scopes)
* **Type**: Boolean
  * `true`: a notification can show the session's name and the start of Claude's reply or question
  * `false`: a notification shows a generic message, such as `Claude is waiting for your input`
* **Default**: `true`

```json ~/.claude.json theme={null}
{
  "showNotificationPreviews": false
}
```

Claude Code ignores this key in `settings.json`.

### `teammateDefaultModel`

> [!WARNING]
>
> Removed in v2.1.234, together with its `/config` row **Default teammate model**. Setting it has no effect on current versions.

Through v2.1.233, you set this key to the model for [agent team](/docs/en/agent-teams#specify-teammates-and-models) teammates your prompt didn't name a model for: an alias such as `"sonnet"`, or `null` to follow the lead's model. For the model Claude Code picks for such teammates now, see [specify teammates and models](/docs/en/agent-teams#specify-teammates-and-models).

* **Scope**: [`Global config`](#scopes). On v2.1.233 and earlier.
* **Type**: string, a model alias or full model ID, or `null`
* **Default**: unset

## See also

* [Configure permissions](/docs/en/permissions): rule syntax, permission modes, and workspace trust
* [Environment variables](/docs/en/env-vars): variables that control Claude Code
* [Tools available to Claude](/docs/en/tools-reference): the built-in tools and how each one behaves
* [Example settings files](/docs/en/settings-example): a personal file, a team file, and an organization's managed file
* [Set up Claude Code for your organization](/docs/en/admin-setup): how organizations decide what to enforce
* [Deploy managed settings](/docs/en/managed-settings): delivery mechanisms, precedence within the managed tier, and invalid entries in managed settings
* [Debug your configuration](/docs/en/debug-your-config): find invalid settings files with the `claude doctor` command