# Advanced setup
Source: https://code.claude.com/docs/en/setup

System requirements, platform-specific installation, version management, and uninstallation for Claude Code.

This page covers system requirements, platform-specific installation details, updates, and uninstallation. For a guided walkthrough of your first session, see the [quickstart](/docs/en/quickstart). If you've never used a terminal before, see the [terminal guide](/docs/en/terminal-guide).

## System requirements

Claude Code runs on the following platforms and configurations:

* **Operating system**:
  * macOS 13.0+
  * Windows 10 1809+ or Windows Server 2019+
  * Ubuntu 20.04+
  * Debian 10+
  * Alpine Linux 3.19+
* **Hardware**: 4 GB+ RAM, x64 or ARM64 processor
* **Network**: internet connection required. See [network configuration](/docs/en/network-config#network-access-requirements).
* **Shell**: Bash, Zsh, PowerShell, or CMD.
* **Location**: [Anthropic supported countries](https://www.anthropic.com/supported-countries)

### Additional dependencies

* **ripgrep**: usually included with Claude Code. If search fails, see [search troubleshooting](/docs/en/troubleshooting#search-and-discovery-issues).
* **Git**: optional. If git is installed, [`claude plugin eval`](/docs/en/plugin-evals#requirements) requires 2.31 or later. [Uploads of a local repository to a cloud session](/docs/en/claude-code-on-the-web#send-local-repositories-without-github) from macOS, Linux, or WSL need git 2.31 or later. Run `git --version` to see your version.

## Install Claude Code

> [!TIP]
>
> Prefer a graphical interface? The [Desktop app](/docs/en/desktop-quickstart) lets you use Claude Code without the terminal. Download it for [macOS](https://claude.ai/claude-code/desktop-download?platform=mac\&utm_source=claude_code\&utm_medium=docs), [Windows](https://claude.ai/claude-code/desktop-download?platform=win\&utm_source=claude_code\&utm_medium=docs), or [Linux](/docs/en/desktop-linux).

To install Claude Code, open a terminal and run the command for your system. If you haven't used a terminal before, the [terminal guide](/docs/en/terminal-guide) shows how to open one and paste the command.

> [tab] Native Install (Recommended)
>
> **macOS, Linux, WSL:**
>
> ```bash theme={null}
> curl -fsSL https://claude.ai/install.sh | bash
> ```
>
> On Windows, your prompt shows `PS C:\` when you're in PowerShell and `C:\` without the `PS` when you're in CMD.
>
> **Windows PowerShell:**
>
> ```powershell theme={null}
> irm https://claude.ai/install.ps1 | iex
> ```
>
> **Windows CMD:**
>
> ```batch theme={null}
> curl -fsSL https://claude.ai/install.cmd -o install.cmd && install.cmd && del install.cmd
> ```
>
> The install command shows no progress while it downloads Claude Code. When the installer finishes, open a new terminal window and run `claude --version`. A working installation prints a version number.
>
> If the install or `claude --version` fails, the fix depends on the error:
>
> * **`command not found` or `not recognized` for `claude`**: see [Verify your PATH](/docs/en/troubleshoot-install#verify-your-path).
> * **`The token '&&' is not a valid statement separator`**: you're in PowerShell, so run the PowerShell command.
> * **`'irm' is not recognized as an internal or external command`**: you're in CMD, so run the CMD command.
> * **`syntax error near unexpected token '<'`, a `403`, or any other error**: see [Troubleshoot installation](/docs/en/troubleshoot-install#find-your-error) to match the error to a fix and for alternative install methods.
>
> [Git for Windows](https://git-scm.com/downloads/win) is recommended on native Windows so Claude Code can use the Bash tool. If Git for Windows is not installed, Claude Code uses PowerShell as the shell tool instead. WSL setups do not need Git for Windows.
>
> > [!NOTE]
> >
> > Native installations automatically update in the background to keep you on the latest version.

> [tab] Homebrew
>
> ```bash theme={null}
> brew install --cask claude-code
> ```
>
> Homebrew offers two casks. `claude-code` tracks the stable release channel, which is typically about a week behind and skips releases with major regressions. `claude-code@latest` tracks the latest channel and receives new versions as soon as they ship.
>
> > [!NOTE]
> >
> > Homebrew installations do not auto-update. Run `brew upgrade claude-code` or `brew upgrade claude-code@latest`, depending on which cask you installed, to get the latest features and security fixes.

> [tab] WinGet
>
> ```powershell theme={null}
> winget install Anthropic.ClaudeCode
> ```
>
> > [!NOTE]
> >
> > WinGet installations do not auto-update. Run `winget upgrade Anthropic.ClaudeCode` periodically to get the latest features and security fixes.

You can also install with [apt, dnf, or apk](/docs/en/setup#install-with-linux-package-managers) on Debian, Fedora, RHEL, and Alpine.

After installation completes, open a terminal in the project you want to work in and start Claude Code:

```bash theme={null}
claude
```

Claude Code opens an interactive session in your terminal.

If you encounter any issues during installation, see [Troubleshoot installation and login](/docs/en/troubleshoot-install).

### Set up on Windows

You can run Claude Code natively on Windows or inside WSL. Pick based on where your projects are located and which features you need:

| Option | Requires | [Sandboxing](/docs/en/sandboxing) | When to use |
| - | - | - | - |
| [Native Windows](#install-on-native-windows) | None; [Git for Windows](https://git-scm.com/downloads/win) is optional | Not supported | Windows-native projects and tools |
| [WSL 2](#install-in-wsl) | WSL 2 enabled | Supported | Linux toolchains or sandboxed command execution |
| [WSL 1](#install-in-wsl) | WSL 1 enabled | Not supported | If WSL 2 is unavailable |

#### Install on native Windows

Run the [install command](#install-claude-code) from PowerShell or CMD. You do not need to run as Administrator. Installing [Git for Windows](https://git-scm.com/downloads/win) is optional. It provides Git Bash, which the [Bash tool](/docs/en/tools-reference#bash-tool-behavior) and the [Monitor tool](/docs/en/tools-reference#monitor-tool) need.

Whether you install from PowerShell or CMD only affects which install command you run. Your prompt shows `PS C:\Users\YourName>` in PowerShell and `C:\Users\YourName>` without the `PS` in CMD. If you're new to the terminal, the [terminal guide](/docs/en/terminal-guide#windows) walks through each step.

The tool that Claude Code uses to run shell commands depends on whether Git for Windows is installed:

* **Without Git for Windows**, Claude Code runs shell commands via the [PowerShell tool](/docs/en/tools-reference#powershell-tool).
* **With Git for Windows**, Claude Code uses Git Bash for the [Bash tool](/docs/en/tools-reference#bash-tool-behavior). If Claude Code can't find Git Bash, set the path in your [settings.json file](/docs/en/settings):

  ```json theme={null}
  {
    "env": {
      "CLAUDE_CODE_GIT_BASH_PATH": "C:\\Program Files\\Git\\bin\\bash.exe"
    }
  }
  ```

When Git for Windows is installed, the PowerShell tool is available alongside Bash: on by default for claude.ai and Console accounts, and enabled with `CLAUDE_CODE_USE_POWERSHELL_TOOL=1` in Amazon Bedrock, Google Cloud's Agent Platform, and Microsoft Foundry sessions. Set it to `0` to turn the tool off. See [PowerShell tool](/docs/en/tools-reference#powershell-tool) for setup and limitations.

#### Install in WSL

Open your WSL distribution and run the Linux installer from the [install instructions](#install-claude-code). You install and launch `claude` inside the WSL terminal, not from PowerShell or CMD.

### Alpine Linux and musl-based distributions

On Alpine and other musl-based distributions, the [install command](#install-claude-code) requires `bash` and `curl`, and Claude Code itself requires `bash` or `zsh`. Alpine doesn't include `bash` or `curl` by default, so the documented install command fails with a `not found` error until you install them.

This example installs the required packages on Alpine:

```bash theme={null}
apk add bash curl
```

## Verify your installation

To confirm Claude Code is working after you install it, run this command in a new terminal window:

```bash theme={null}
claude --version
```

A working installation prints a version number such as `2.1.211 (Claude Code)`.

If the command fails with `command not found` or `not recognized`, see [Verify your PATH](/docs/en/troubleshoot-install#verify-your-path). For another error, see [Troubleshoot installation and login](/docs/en/troubleshoot-install).

For a more detailed check of your installation and configuration, run [`claude doctor`](/docs/en/troubleshooting#get-more-help):

```bash theme={null}
claude doctor
```

`claude doctor` prints read-only installation and settings diagnostics without starting a session, including install health, settings-file validation errors, and any warnings with suggested fixes.

## Authenticate

Claude Code requires a Pro, Max, Ultra, Team, Enterprise, or Console account. The free claude.ai plan does not include Claude Code access. You can also use Claude Code with a third-party API provider like [Amazon Bedrock](/docs/en/amazon-bedrock), [Google Cloud's Agent Platform](/docs/en/google-vertex-ai), or [Microsoft Foundry](/docs/en/microsoft-foundry).

After installing, log in by running `claude` and following the browser prompts. If you've set the `ANTHROPIC_API_KEY` environment variable and you approve the key when Claude Code asks whether to use it, Claude Code skips the login prompt. See [Authentication](/docs/en/authentication) for all account types and team setup options.

## Update Claude Code

Native installations automatically update in the background. You can [configure the release channel](#configure-release-channel) to control whether you receive updates immediately or on a delayed stable schedule, or [disable auto-updates](#disable-auto-updates) entirely. Homebrew, WinGet, and [Linux package manager](#install-with-linux-package-managers) installations require manual updates by default.

### Auto-updates

Claude Code checks for updates on startup and periodically while running. Updates download and install in the background, then take effect the next time you start Claude Code.

Run `claude doctor` in your shell to see the result of the last update attempt Claude Code recorded. On a native installation, if it reports a failed attempt, see [`Auto-update failed` in the session footer](/docs/en/troubleshoot-install#auto-update-failed) for what to do next.

If an npm global install can't auto-update because the npm global directory isn't writable, Claude Code shows a one-time notice at startup, and `claude doctor` lists the available fixes. See [permission errors during installation](/docs/en/troubleshoot-install#permission-errors-during-installation) for details.

> [!NOTE]
>
> Homebrew, WinGet, apt, dnf, and apk installations do not auto-update by default; see below to opt in for Homebrew and WinGet. To upgrade Homebrew manually, run `brew upgrade claude-code` or `brew upgrade claude-code@latest`, depending on which cask you installed. For WinGet, run `winget upgrade Anthropic.ClaudeCode`. For Linux package managers, see the upgrade commands in [Install with Linux package managers](#install-with-linux-package-managers).
>
> To have Claude Code run the upgrade command for you on Homebrew or WinGet, set [`CLAUDE_CODE_PACKAGE_MANAGER_AUTO_UPDATE`](/docs/en/env-vars) to `1`. Claude Code then runs the upgrade in the background when a new version is available and shows a restart prompt on success. The upgrade targets only the Claude Code package and does not affect other software you have installed.
>
> On WinGet the upgrade may fail while Claude Code is running because Windows locks the executable. In that case Claude Code shows the manual command instead. apt, dnf, and apk continue to require a manual upgrade because those commands need elevated privileges.
>
> **Known issue:** Claude Code may notify you of updates before the new version is available in these package managers. If an upgrade fails, wait and try again later.
>
> Homebrew keeps old versions on disk after upgrades. Run `brew cleanup` periodically to reclaim disk space.

#### Custom launchers

On macOS and Linux, the native installer manages the launcher at `~/.local/bin/claude` as a symlink into `~/.local/share/claude/versions/`. If you replace it with your own script, your script stays in place through auto-update and `claude update`. New versions still install under `versions/`, but you keep running whichever version your launcher starts.

With a custom launcher, Claude Code also keeps every installed version on disk because it can't tell which version the launcher needs. `claude doctor` reports that the launcher `was not created by the native installer`.

#### Restore the managed launcher

To let Claude Code manage `~/.local/bin/claude` again, replace your custom launcher with a symlink to an installed version:

1. If you want to keep your launcher, copy `~/.local/bin/claude` to another folder. Step 3 overwrites it.

2. In your shell, list the installed versions:

   ```bash theme={null}
   ls ~/.local/share/claude/versions/
   ```

3. Create the symlink. For `VERSION`, use a version number from the list.

   ```bash theme={null}
   ln -sfn ~/.local/share/claude/versions/VERSION ~/.local/bin/claude
   ```

4. Run `claude doctor` and check that the launcher warning is gone.

### Configure release channel

Control which release channel Claude Code follows for auto-updates and `claude update` with the `autoUpdatesChannel` setting:

* `"latest"`, the default: receive new features, including support for new models, as soon as they're released
* `"stable"`: use a version that is typically about one week old, skipping releases with major regressions

Configure this via `/config` → **Auto-update channel**, or add it to your [settings.json file](/docs/en/settings):

```json theme={null}
{
  "autoUpdatesChannel": "stable"
}
```

If you choose the stable channel, a native installation can move down to a version that's older than yours. To avoid the downgrade, also [pin a minimum version](#pin-a-minimum-version).

For enterprise deployments, you can enforce a consistent release channel across your organization using [managed settings](/docs/en/managed-settings).

Homebrew installations choose a channel by cask name instead of this setting: `claude-code` tracks stable and `claude-code@latest` tracks latest.

Installations from the apt, dnf, and apk repositories choose a channel by repository instead of this setting. To switch one, follow [Install with Linux package managers](#install-with-linux-package-managers).

### Pin a minimum version

To move a native installation to the `"stable"` [release channel](#configure-release-channel) without a downgrade, set [`minimumVersion`](/docs/en/settings-reference#minimumversion) to the version you're running. Background auto-updates and `claude update` refuse to install any version below the minimum.

Set the minimum in `/config` to have Claude Code fill in your current version, or in your settings file to type the number yourself:

* **In `/config`**: switch **Auto-update channel** to stable, then select the option to stay on your current version. If you switch back to latest in `/config`, Claude Code clears the minimum.
* **In your [settings file](/docs/en/settings)**: run `claude --version` in your shell, and set `minimumVersion` to the number at the start of the output. In the same edit, set `autoUpdatesChannel` to `"stable"`.

This `~/.claude/settings.json` switches an installation on version 2.1.323 to stable:

```json theme={null}
{
  "autoUpdatesChannel": "stable",
  "minimumVersion": "2.1.323"
}
```

The installation stays on 2.1.323 until the stable channel serves a newer version.

#### Set version limits for your organization

To enforce an organization-wide minimum that user and project settings can't override, set the `minimumVersion` key in [managed settings](/docs/en/managed-settings).

The `minimumVersion` pin only constrains updates. To make Claude Code refuse to start outside a version range, also set the managed settings [`requiredMinimumVersion`](/docs/en/settings-reference#requiredminimumversion) and [`requiredMaximumVersion`](/docs/en/settings-reference#requiredmaximumversion).

### Disable auto-updates

To turn off background updates, set the `DISABLE_AUTOUPDATER` variable to `"1"` in the `env` key of your [`settings.json`](/docs/en/settings-reference#env) file:

```json theme={null}
{
  "env": {
    "DISABLE_AUTOUPDATER": "1"
  }
}
```

On a native or npm installation, confirm the change took effect by running `claude doctor` and checking that the `Auto-updates` line shows `disabled (set by env: DISABLE_AUTOUPDATER)` instead of `enabled`.

To also block `claude update` and `claude install`, set the [`DISABLE_UPDATES`](/docs/en/env-vars) variable instead. Use this when you distribute Claude Code through your own channels and need users to stay on the version you provide.

### Update manually

To apply an update immediately without waiting for the next background check, run:

```bash theme={null}
claude update
```

When an update installs, the command prints a line that ends with `to version <new version>`. If you're already on the newest version, it reports `Claude Code is up to date (<version>)`. Installs managed by Homebrew, WinGet, or apk report `Claude is up to date!` instead.

## Advanced installation options

These options are for installing a specific version, Linux package managers, npm, network storage, and verifying binary integrity.

### Install a specific version

The native installer accepts either a specific version number or a release channel (`latest` or `stable`). The channel you choose at install time becomes your default for auto-updates. See [configure release channel](#configure-release-channel) for more information.

To install the latest version (default):

> [tab] macOS, Linux, WSL
>
> ```bash theme={null}
> curl -fsSL https://claude.ai/install.sh | bash
> ```

> [tab] Windows PowerShell
>
> ```powershell theme={null}
> irm https://claude.ai/install.ps1 | iex
> ```

> [tab] Windows CMD
>
> ```batch theme={null}
> curl -fsSL https://claude.ai/install.cmd -o install.cmd && install.cmd && del install.cmd
> ```

To install the stable version:

> [tab] macOS, Linux, WSL
>
> ```bash theme={null}
> curl -fsSL https://claude.ai/install.sh | bash -s stable
> ```

> [tab] Windows PowerShell
>
> ```powershell theme={null}
> & ([scriptblock]::Create((irm https://claude.ai/install.ps1))) stable
> ```

> [tab] Windows CMD
>
> ```batch theme={null}
> curl -fsSL https://claude.ai/install.cmd -o install.cmd && install.cmd stable && del install.cmd
> ```

To install a specific version number:

> [tab] macOS, Linux, WSL
>
> ```bash theme={null}
> curl -fsSL https://claude.ai/install.sh | bash -s 2.1.89
> ```

> [tab] Windows PowerShell
>
> ```powershell theme={null}
> & ([scriptblock]::Create((irm https://claude.ai/install.ps1))) 2.1.89
> ```

> [tab] Windows CMD
>
> ```batch theme={null}
> curl -fsSL https://claude.ai/install.cmd -o install.cmd && install.cmd 2.1.89 && del install.cmd
> ```

To confirm which version installed, run `claude --version`: the command prints the exact version you passed, such as `2.1.89 (Claude Code)`.

### Install with Linux package managers

Claude Code publishes signed apt, dnf, and apk repositories. Each repository offers two channels: `stable` serves a version that is typically about one week old, skipping releases with major regressions, and `latest` serves every release as soon as it ships. The commands below configure the `stable` channel, which fits most users; each tab also shows the `latest` repository URL. Package manager installations do not auto-update through Claude Code; updates arrive through your normal system upgrade workflow.

All repositories are signed with the [Claude Code release signing key](#binary-integrity-and-code-signing). Before trusting the key, verify it as described in each tab.

> [tab] apt
>
> For Debian and Ubuntu. The install commands below download the signing key with `curl` and verify it with `gpg`, which fresh Debian and Ubuntu installations may not include. If either command reports `command not found`, install both first:
>
> ```bash theme={null}
> sudo apt install curl gnupg
> ```
>
> Create a directory for the signing key, then download the key into it:
>
> ```bash theme={null}
> sudo install -d -m 0755 /etc/apt/keyrings
> sudo curl -fsSL https://downloads.claude.ai/keys/claude-code.asc \
>   -o /etc/apt/keyrings/claude-code.asc
> ```
>
> If this download fails, `apt update` later fails with `NO_PUBKEY BAA929FF1A7ECACE`. Confirm the key downloaded and belongs to Anthropic before continuing:
>
> ```bash theme={null}
> gpg --show-keys /etc/apt/keyrings/claude-code.asc
> ```
>
> The only fingerprint gpg prints should be `31DDDE24DDFAB679F42D7BD2BAA929FF1A7ECACE`. If gpg prints one of these errors instead, fix it and rerun the `gpg` command:
>
> * **`No such file or directory` or `no valid OpenPGP data found`**: the download failed or returned the wrong content. Confirm your network can reach `downloads.claude.ai`, then rerun the download command.
> * **`Permission denied`**: your system saved the key so that only root can read it. Because apt reads the key as a non-root user, `apt update` would fail with `is not signed`. Make the key readable by all users:
>
>   ```bash theme={null}
>   sudo chmod a+r /etc/apt/keyrings/claude-code.asc
>   ```
>
> Register the repository on the `stable` channel and install:
>
> ```bash theme={null}
> echo "deb [signed-by=/etc/apt/keyrings/claude-code.asc] https://downloads.claude.ai/claude-code/apt/stable stable main" \
>   | sudo tee /etc/apt/sources.list.d/claude-code.list
> sudo apt update
> sudo apt install claude-code
> ```
>
> To use the `latest` channel instead, both the URL path and the suite name change. Use this `deb` line:
>
> ```bash theme={null}
> echo "deb [signed-by=/etc/apt/keyrings/claude-code.asc] https://downloads.claude.ai/claude-code/apt/latest latest main" \
>   | sudo tee /etc/apt/sources.list.d/claude-code.list
> ```
>
> To upgrade later, run `sudo apt update && sudo apt upgrade claude-code`.

> [tab] dnf
>
> For Fedora and RHEL. The following commands configure the `stable` channel:
>
> ```bash theme={null}
> sudo tee /etc/yum.repos.d/claude-code.repo <<'EOF'
> [claude-code]
> name=Claude Code
> baseurl=https://downloads.claude.ai/claude-code/rpm/stable
> enabled=1
> gpgcheck=1
> gpgkey=https://downloads.claude.ai/keys/claude-code.asc
> EOF
> sudo dnf install claude-code
> ```
>
> To use the `latest` channel instead, set `baseurl` to the `latest` repository:
>
> ```ini theme={null}
> baseurl=https://downloads.claude.ai/claude-code/rpm/latest
> ```
>
> dnf downloads the key on first install and prompts you to confirm the fingerprint. Verify it matches `31DD DE24 DDFA B679 F42D 7BD2 BAA9 29FF 1A7E CACE` before accepting.
>
> To upgrade later, run `sudo dnf upgrade claude-code`.

> [tab] apk
>
> For Alpine Linux. The following commands configure the `stable` channel:
>
> ```sh theme={null}
> wget -O /etc/apk/keys/claude-code.rsa.pub \
>   https://downloads.claude.ai/keys/claude-code.rsa.pub
> echo "https://downloads.claude.ai/claude-code/apk/stable" >> /etc/apk/repositories
> apk add bash claude-code
> ```
>
> To switch to the `latest` channel, remove the `stable` repository line and add the `latest` repository:
>
> ```sh theme={null}
> sed -i '\|downloads.claude.ai/claude-code/apk/stable|d' /etc/apk/repositories
> echo "https://downloads.claude.ai/claude-code/apk/latest" >> /etc/apk/repositories
> ```
>
> Verify the downloaded key with `sha256sum /etc/apk/keys/claude-code.rsa.pub`, which should report `395759c1f7449ef4cdef305a42e820f3c766d6090d142634ebdb049f113168b6`.
>
> To upgrade later, run `apk update && apk upgrade claude-code`.

### Install with npm

> [!NOTE]
>
> If `npm --version` prints a version starting with `12` in your shell, follow [Fix an npm 12 install](/docs/en/troubleshoot-install#fix-an-npm-12-install) instead. Don't install with `sudo`. Claude Code runs npm without `sudo` when it updates itself, so an install that needs `sudo` can't update automatically.

You can also install Claude Code as a global npm package. The npm package requires [Node.js 18 or later](https://nodejs.org/en/download). On an older Node.js version, npm by default prints an `EBADENGINE` warning and completes the install.

```bash theme={null}
npm install -g @anthropic-ai/claude-code@latest
```

The npm package installs the same native binary as the standalone installer. npm pulls the binary in through a per-platform optional dependency such as `@anthropic-ai/claude-code-darwin-arm64`, and a postinstall step links it into place. The installed `claude` binary does not itself invoke Node.

Supported npm install platforms are `darwin-arm64`, `darwin-x64`, `linux-x64`, `linux-arm64`, `linux-x64-musl`, `linux-arm64-musl`, `win32-x64`, and `win32-arm64`. Your package manager must allow optional dependencies. See [troubleshooting](/docs/en/troubleshoot-install#native-binary-not-found-after-npm-install) if the binary is missing after install.

To upgrade an npm installation, run `npm install -g @anthropic-ai/claude-code@latest`. Avoid `npm update -g`, which respects the semver range from the original install and may not move you to the newest release.

> [!WARNING]
>
> Do NOT use `sudo npm install -g` as this can lead to permission issues and security risks. If you encounter permission errors, see [troubleshooting permission errors](/docs/en/troubleshoot-install#permission-errors-during-installation).

### Install on network storage

A running session reads parts of the Claude Code executable from disk as it works, not only at startup. If the file becomes unreadable mid-session, for example because it was truncated or deleted on network storage, the session crashes. On Linux, your shell reports this as a `Bus error`.

When home directories live on network storage, such as an NFS home mounted on several machines, lay out installs so that each session's executable stays readable until the session ends:

* **Install on local disk**: put the binary on each machine's local filesystem, for example with a [Linux package manager](#install-with-linux-package-managers) or your own deployment tooling. A per-user npm prefix and the native installer's default `~/.local/share/claude/versions/` directory both sit in the home directory.
* **Keep each version in its own directory**: upgrading an npm installation in place with `npm install -g` deletes the previous binary. On storage that several machines share, that removes the file that sessions on the other machines are still running. Install each new version next to the old ones and move users to it.
* **Delete an old version only when no machine can still be running it**: a machine can't see processes running on other machines, so checking for running processes before you delete isn't enough.
* **Turn off Claude Code's own updates**: set [`DISABLE_UPDATES`](/docs/en/env-vars) and install new versions with your own tooling. Otherwise an auto-update of an npm installation on one machine runs the same in-place upgrade and removes the binary that sessions on other machines are running. Setting `DISABLE_AUTOUPDATER` alone isn't enough, because users can still run `claude update` and `claude install`. See [Disable auto-updates](#disable-auto-updates).

The native installer deletes old versions from `~/.local/share/claude/versions/` on its own, which matters when that directory is on shared storage. Besides the version the launcher points to and any version a session on the same machine is running, it keeps the two newest versions and can delete the rest.

A session on another machine that is running a deleted version loses its binary. With a [custom launcher](#custom-launchers), Claude Code keeps every installed version and leaves cleanup to you.

### Binary integrity and code signing

Each release publishes a `manifest.json` containing SHA256 checksums for every platform binary. The manifest is signed with an Anthropic GPG key, so verifying the signature on the manifest transitively verifies every binary it lists.

#### Verify the manifest signature

Steps 1-3 require a POSIX shell with `gpg` and `curl`. On Windows, run them in Git Bash or WSL. Step 4 includes a PowerShell option.

**1. Download and import the public key**

The release signing key is published at a fixed URL.

```bash theme={null}
curl -fsSL https://downloads.claude.ai/keys/claude-code.asc | gpg --import
```

Display the fingerprint of the imported key.

```bash theme={null}
gpg --fingerprint security@anthropic.com
```

Confirm the output includes this fingerprint:

```text theme={null}
31DD DE24 DDFA B679 F42D  7BD2 BAA9 29FF 1A7E CACE
```

**2. Download the manifest and signature**

Set `VERSION` to the release you want to verify.

```bash theme={null}
REPO=https://downloads.claude.ai/claude-code-releases
VERSION=2.1.89
curl -fsSLO "$REPO/$VERSION/manifest.json"
curl -fsSLO "$REPO/$VERSION/manifest.json.sig"
```

**3. Verify the signature**

Verify the detached signature against the manifest.

```bash theme={null}
gpg --with-fingerprint --verify manifest.json.sig manifest.json
```

A valid result reports `Good signature from "Anthropic Claude Code Release Signing <security@anthropic.com>"`. With default settings, `gpg` also prints `WARNING: This key is not certified with a trusted signature!` for a freshly imported key. This is expected. The `Good signature` line confirms the cryptographic check passed.

To check that Anthropic's key signed the manifest, compare the `Primary key fingerprint` line at the end of the output with the fingerprint this page lists in Step 1. If they match and the output shows no `BAD signature`, continue to Step 4. Otherwise, don't use this manifest.

**4. Check the binary against the manifest**

Compare the SHA256 checksum of the binary with the value listed under `platforms.<platform>.checksum` in `manifest.json`. The commands below assume a `claude` binary in the current directory. To verify an installed native binary instead, run the command against `~/.local/share/claude/versions/VERSION`, replacing VERSION with the release you set in Step 2.

> [tab] Linux
>
> ```bash theme={null}
> sha256sum claude
> ```

> [tab] macOS
>
> ```bash theme={null}
> shasum -a 256 claude
> ```

> [tab] Windows PowerShell
>
> ```powershell theme={null}
> (Get-FileHash claude.exe -Algorithm SHA256).Hash.ToLower()
> ```

> [!NOTE]
>
> Manifest signatures are available for releases from `2.1.89` onward. Earlier releases publish checksums in `manifest.json` without a detached signature.

#### Platform code signatures

In addition to the signed manifest, individual binaries carry platform-native code signatures where supported.

* **macOS**: signed by "Anthropic PBC" and notarized by Apple. Verify with `codesign --verify --verbose ./claude`.
* **Windows**: signed by "Anthropic, PBC". Verify with `Get-AuthenticodeSignature .\claude.exe`.
* **Linux**: binaries are not individually code-signed. If you download directly from the `claude-code-releases` bucket or use the native installer, verify integrity with the manifest signature above. If you install with [apt, dnf, or apk](#install-with-linux-package-managers), your package manager verifies signatures automatically using the repository signing key.

#### Allowlist Claude Code in macOS endpoint security software

If endpoint security software blocks Claude Code on macOS, allowlist it by its Team ID and signing identifier so your allowlist rule keeps matching after an update. The Claude Code CLI and the binary bundled in the [VS Code extension](/docs/en/vs-code) are both signed with these values:

* **Team ID**: `Q6L2SF6YDW`, which other Anthropic apps such as Claude Desktop also use
* **Signing identifier**: `com.anthropic.claude-code`

If your rule matches a file hash or an exact path, an update can break it. Each release has a new hash, and the native installer, Homebrew, and the VS Code extension put each version's binary at a new path.

## Uninstall Claude Code

To remove Claude Code, follow the instructions for your installation method. If `claude` still runs afterward, you likely have a second installation or a leftover shell alias from an older installer. See [Check for conflicting installations](/docs/en/troubleshoot-install#check-for-conflicting-installations) to find and remove it.

### Uninstall a native installation

To uninstall a native installation of Claude Code, remove the binary and version files:

> [tab] macOS, Linux, WSL
>
> ```bash theme={null}
> rm -f ~/.local/bin/claude
> rm -rf ~/.local/share/claude
> ```
>
> To remove the `PATH` entry that the installer added, check your shell startup files, such as `~/.zshrc`. In each file that has the comment `# Added by Claude Code's installer`, delete the comment and the `PATH` line under it.

> [tab] Windows PowerShell
>
> ```powershell theme={null}
> Remove-Item -Path "$env:USERPROFILE\.local\bin\claude.exe" -Force
> Remove-Item -Path "$env:USERPROFILE\.local\share\claude" -Recurse -Force
> ```
>
> To remove the `PATH` entry that the installer added, open **System Properties > Environment Variables** and edit your user `Path` variable. Delete any entry that ends in `.local\share\claude\bin`.

### Uninstall with Homebrew

Remove the Homebrew cask you installed. If you installed the stable cask:

```bash theme={null}
brew uninstall --cask claude-code
```

If you installed the latest cask:

```bash theme={null}
brew uninstall --cask claude-code@latest
```

### Uninstall with WinGet

Remove the WinGet package:

```powershell theme={null}
winget uninstall Anthropic.ClaudeCode
```

### Uninstall with apt, dnf, or apk

To uninstall Claude Code with apt, dnf, or apk, remove the package and the repository configuration:

> [tab] apt
>
> ```bash theme={null}
> sudo apt remove claude-code
> sudo rm /etc/apt/sources.list.d/claude-code.list /etc/apt/keyrings/claude-code.asc
> ```

> [tab] dnf
>
> ```bash theme={null}
> sudo dnf remove claude-code
> sudo rm /etc/yum.repos.d/claude-code.repo
> ```

> [tab] apk
>
> ```sh theme={null}
> apk del claude-code
> sed -i '\|downloads.claude.ai/claude-code/apk|d' /etc/apk/repositories
> rm /etc/apk/keys/claude-code.rsa.pub
> ```

### Uninstall with npm

Remove the global npm package:

```bash theme={null}
npm uninstall -g @anthropic-ai/claude-code
```

### Remove configuration files

> [!WARNING]
>
> Removing configuration files will delete all your settings, allowed tools, MCP server configurations, and session history.

The VS Code extension, the JetBrains plugin, and the Desktop app also write to `~/.claude/`. If any of them is still installed, the directory is recreated the next time it runs. To remove Claude Code completely, uninstall the [VS Code extension](/docs/en/vs-code-settings#uninstall-the-extension), the JetBrains plugin, and the Desktop app before deleting these files.

To remove Claude Code settings and cached data:

> [tab] macOS, Linux, WSL
>
> ```bash theme={null}
> # Remove user settings and state
> rm -rf ~/.claude
> rm ~/.claude.json
>
> # Remove project-specific settings (run from your project directory)
> rm -rf .claude
> rm -f .mcp.json
> ```

> [tab] Windows PowerShell
>
> ```powershell theme={null}
> # Remove user settings and state
> Remove-Item -Path "$env:USERPROFILE\.claude" -Recurse -Force
> Remove-Item -Path "$env:USERPROFILE\.claude.json" -Force
>
> # Remove project-specific settings (run from your project directory)
> Remove-Item -Path ".claude" -Recurse -Force
> Remove-Item -Path ".mcp.json" -Force
> ```