# Enterprise deployment overview
Source: https://code.claude.com/docs/en/third-party-integrations

Learn how Claude Code can integrate with various third-party services and infrastructure to meet enterprise deployment requirements.

Organizations can deploy Claude Code through Anthropic directly or through a cloud provider. This page helps you choose the right configuration.

**Deploying Claude Code across your organization?** Talk to sales about enterprise plans, SSO, and centralized billing.

View plans
Contact sales

## Compare deployment options

For most organizations, Claude for Teams or Claude for Enterprise provides the best experience. Team members get access to both Claude Code and Claude on the web with a single subscription, centralized billing, and no infrastructure setup required.

**Claude for Teams** is self-service and includes collaboration features, admin tools, SSO, billing management, and [server-managed settings](/docs/en/server-managed-settings) for organization-wide Claude Code configuration. Best for smaller teams that need to get started quickly.

**Claude for Enterprise** adds domain capture, role-based permissions, and compliance API access. Best for larger organizations with security and compliance requirements.

Learn more about [Team plans](https://support.claude.com/en/articles/9266767-what-is-the-team-plan) and [Enterprise plans](https://support.claude.com/en/articles/9797531-what-is-the-enterprise-plan).

The deployment options compared below cover where model inference runs. To run Claude Code [cloud sessions](/docs/en/claude-code-on-the-web) on compute your organization operates, see [self-hosted environments](/docs/en/self-hosted-environments).

If your organization has specific infrastructure requirements, compare the options below:

<table>
  <thead>
    <tr>
      <th>Feature</th>
      <th>Claude for Teams/Enterprise</th>
      <th>Anthropic Console</th>
      <th>Amazon Bedrock</th>
      <th>Claude Platform on AWS</th>
      <th>Google Cloud's Agent Platform, formerly Vertex AI</th>
      <th>Microsoft Foundry</th>
    </tr>
  </thead>

  <tbody>
    <tr>
      <td>Best for</td>
      <td>Most organizations (recommended)</td>
      <td>Individual developers</td>
      <td>AWS-native deployments</td>
      <td>AWS Marketplace billing with Claude API features</td>
      <td>GCP-native deployments</td>
      <td>Azure-native deployments</td>
    </tr>

    <tr>
      <td>Billing</td>
      <td>**Teams:** per-seat subscription with PAYG available, see [pricing](https://claude.com/pricing?utm_source=claude_code\&utm_medium=docs\&utm_content=third_party_pricing#team-&-enterprise)\
      **Enterprise:** [Contact Sales](https://claude.com/contact-sales?utm_source=claude_code\&utm_medium=docs\&utm_content=third_party_enterprise)</td>
      <td>PAYG</td>
      <td>PAYG through AWS</td>
      <td>PAYG through AWS Marketplace</td>
      <td>PAYG through GCP</td>
      <td>PAYG through Azure</td>
    </tr>

    <tr>
      <td>Regions</td>
      <td>Supported [countries](https://www.anthropic.com/supported-countries)</td>
      <td>Supported [countries](https://www.anthropic.com/supported-countries)</td>
      <td>Multiple AWS [regions](https://docs.aws.amazon.com/bedrock/latest/userguide/models-regions.html)</td>
      <td>Multiple AWS regions</td>
      <td>Multiple GCP [regions](https://cloud.google.com/vertex-ai/generative-ai/docs/learn/locations)</td>
      <td>Multiple Azure [regions](https://azure.microsoft.com/en-us/explore/global-infrastructure/products-by-region/)</td>
    </tr>

    <tr>
      <td>Prompt caching</td>
      <td>Enabled by default</td>
      <td>Enabled by default</td>
      <td>Enabled by default</td>
      <td>Enabled by default</td>
      <td>Enabled by default</td>
      <td>Enabled by default</td>
    </tr>

    <tr>
      <td>Authentication</td>
      <td>claude.ai SSO or email</td>
      <td>API key or a [Console sign-in without one](/docs/en/authentication#sign-in-without-an-api-key)</td>
      <td>API key or AWS credentials</td>
      <td>API key or AWS credentials</td>
      <td>GCP credentials</td>
      <td>API key or Microsoft Entra ID</td>
    </tr>

    <tr>
      <td>Cost tracking</td>
      <td>Usage dashboard</td>
      <td>Usage dashboard</td>
      <td>AWS Cost Explorer</td>
      <td>AWS Cost Explorer</td>
      <td>GCP Billing</td>
      <td>Azure Cost Management</td>
    </tr>

    <tr>
      <td>Includes Claude on web</td>
      <td>Yes</td>
      <td>No</td>
      <td>No</td>
      <td>No</td>
      <td>No</td>
      <td>No</td>
    </tr>

    <tr>
      <td>Enterprise features</td>
      <td>Team management, SSO, usage monitoring</td>
      <td>None</td>
      <td>IAM policies, CloudTrail</td>
      <td>IAM policies, CloudTrail</td>
      <td>IAM roles, Cloud Audit Logs</td>
      <td>RBAC policies, Azure Monitor</td>
    </tr>
  </tbody>
</table>

For a feature-by-feature breakdown of what's available on each option, see [Feature availability](/docs/en/feature-availability).

Select a deployment option to view setup instructions:

* [Claude for Teams or Enterprise](/docs/en/authentication#claude-for-teams-or-enterprise)
* [Anthropic Console](/docs/en/authentication#claude-console-authentication)
* [Claude apps gateway](/docs/en/claude-apps-gateway), a self-hosted gateway that adds IdP sign-in in front of your cloud provider or the Anthropic API
* [Amazon Bedrock](/docs/en/amazon-bedrock)
* [Claude Platform on AWS](/docs/en/claude-platform-on-aws)
* [Claude Models on Google Cloud (Anthropic managed)](/docs/en/claude-models-on-google-cloud-anthropic-managed)
* [Google Cloud's Agent Platform](/docs/en/google-vertex-ai)
* [Microsoft Foundry](/docs/en/microsoft-foundry)

For Amazon Bedrock and Google Vertex AI, you can also run `claude` and select **3rd-party platform** at the login prompt to launch an interactive setup wizard.

## Configure proxies and gateways

You may need to configure a corporate proxy or LLM gateway if your organization has specific network or management requirements. These are different configurations that can be used together:

* **Corporate proxy**: Routes traffic through an HTTP/HTTPS proxy. Use this if your organization requires all outbound traffic to pass through a proxy server for security monitoring, compliance, or network policy enforcement. Configure with the `HTTPS_PROXY` or `HTTP_PROXY` environment variables. Learn more in [Enterprise network configuration](/docs/en/network-config).
* **LLM Gateway**: A service that sits between Claude Code and the cloud provider to handle authentication and routing. Use this if you need centralized usage tracking across teams, custom rate limiting or budgets, or centralized authentication management. Configure with the `ANTHROPIC_BASE_URL`, `ANTHROPIC_BEDROCK_BASE_URL`, `ANTHROPIC_AWS_BASE_URL`, `ANTHROPIC_VERTEX_BASE_URL`, or `ANTHROPIC_FOUNDRY_BASE_URL` environment variables. Learn more in [LLM gateways](/docs/en/llm-gateway).

For the per-provider environment variables that route Amazon Bedrock, Microsoft Foundry, or Google Cloud's Agent Platform through an LLM gateway, see [route to a cloud provider through a gateway](/docs/en/llm-gateway-connect#route-to-a-cloud-provider-through-a-gateway). Run `/status` in Claude Code to verify which provider, base URL, and proxy a session is using.

If your organization uses [customer-managed encryption keys](https://platform.claude.com/docs/en/manage-claude/cmek) (CMEK) and routes Claude Code through an LLM gateway or a custom `ANTHROPIC_BASE_URL`, CMEK doesn't apply to Claude Code's operational telemetry on those sessions. To turn telemetry off for every developer, deliver `DISABLE_TELEMETRY` through managed settings as shown in [Turn telemetry off for your organization](/docs/en/managed-settings#turn-telemetry-off-for-your-organization).

## Best practices for organizations

### Invest in documentation and memory

Invest in documentation so that Claude Code understands your codebase. Organizations can deploy CLAUDE.md files at multiple levels. See [where CLAUDE.md files can live](/docs/en/memory#choose-where-to-put-claude-md-files) and [how to deploy an organization-wide CLAUDE.md](/docs/en/memory#deploy-organization-wide-claude-md).

### Simplify deployment

If you have a custom development environment, creating a "one click" way to install Claude Code is key to growing adoption across an organization.

### Start with guided usage

Encourage new users to try Claude Code for codebase Q\&A, or on smaller bug fixes or feature requests. Ask Claude Code to make a plan. Check Claude's suggestions and give feedback if it's off-track. Over time, as users understand this new paradigm better, then they'll be more effective at letting Claude Code run more agentically.

### Pin model versions for cloud providers

If you deploy through [Amazon Bedrock](/docs/en/amazon-bedrock), [Google Cloud's Agent Platform](/docs/en/google-vertex-ai), [Microsoft Foundry](/docs/en/microsoft-foundry), or [Claude Platform on AWS](/docs/en/claude-platform-on-aws), pin specific model versions using `ANTHROPIC_DEFAULT_FABLE_MODEL`, `ANTHROPIC_DEFAULT_OPUS_MODEL`, `ANTHROPIC_DEFAULT_SONNET_MODEL`, and `ANTHROPIC_DEFAULT_HAIKU_MODEL`. Without pinning, model aliases resolve to Claude Code's built-in default for that provider, which can lag the newest release and may not yet be enabled in your account. Pinning lets you control when your users move to a new model. See [Model configuration](/docs/en/model-config#pin-models-for-third-party-deployments) for what each provider does when the default is unavailable.

### Configure security policies

To control what Claude Code is allowed to do, set [permission rules in managed settings](/docs/en/permissions#managed-settings).

To limit which API providers a managed machine may use, set the [`allowedProviders`](/docs/en/settings-reference#allowedproviders) key in [endpoint-managed settings](/docs/en/managed-settings#choose-a-delivery-mechanism). Requires Claude Code v2.1.285 or later.

This example allows only Amazon Bedrock:

```json managed-settings.json theme={null}
{
  "allowedProviders": ["bedrock"]
}
```

If you also enable the Mantle endpoint, list `"mantle"` too. For some endpoints, also [set an endpoint variable in a managed `env` block](/docs/en/settings-reference#endpoints-that-need-a-pin-in-managed-env).

> [!NOTE]
>
> With Desktop signed in to claude.ai, a Cowork session [running directly on the user's machine](/docs/en/managed-settings#where-and-when-a-policy-applies) counts as [`"anthropic"`](/docs/en/settings-reference#allowedproviders). If you omit `"anthropic"` from `allowedProviders` in an MDM policy or managed settings file, that session is refused. If you include it, the list also allows sessions sent to Anthropic directly.

### Use MCP for integrations

MCP is a great way to give Claude Code more information, such as connecting to ticket management systems or error logs. Have one central team configure MCP servers and check a `.mcp.json` configuration into the codebase so that all users benefit. [Learn more](/docs/en/mcp).

## Next steps

Once you've chosen a deployment option and configured access for your team:

1. **Roll out to your team**: Share installation instructions and have team members [install Claude Code](/docs/en/setup) and authenticate with their credentials.
2. **Set up shared configuration**: Create a [CLAUDE.md file](/docs/en/memory) in your repositories to help Claude Code understand your codebase and coding standards.
3. **Configure permissions**: Review [security settings](/docs/en/security) to define what Claude Code can and cannot do in your environment.