# Zero data retention
Source: https://code.claude.com/docs/en/zero-data-retention

Learn about Zero Data Retention (ZDR) for Claude Code, available to qualified accounts on Claude for Enterprise, including scope, disabled features, and how to request enablement.

Zero Data Retention (ZDR) for Claude Code is available to qualified accounts on Claude for Enterprise. When ZDR is enabled, prompts and model responses generated during Claude Code sessions are processed in real time and not stored by Anthropic after the response is returned, except where needed to comply with law or combat misuse.

> [!NOTE]
>
> ZDR is not included in the standard Claude for Enterprise plan and cannot be enabled from your admin settings. It is available to qualified accounts and requires separate enablement by Anthropic. If your organization requires ZDR, [contact sales](https://www.anthropic.com/contact-sales?utm_source=claude_code\&utm_medium=docs\&utm_content=zero_data_retention_request) or your Anthropic account team to confirm eligibility.

Claude for Enterprise organizations that have enabled HIPAA can bring local sessions in the Claude Code CLI and the Code tab in Claude Desktop under their Business Associate Agreement (BAA) without ZDR once the unified HIPAA configuration, or the earlier (local mode) one, is applied. See [Set up Claude Code for a HIPAA-ready organization](/docs/en/hipaa-setup). Organizations without the HIPAA configuration still need ZDR for BAA coverage of Claude Code. See the [Implementation Guide](https://trust.anthropic.com/resources?s=l1wrssd9hsbi4gak0tp5a6\&name=%5Banthropic%5D-hipaa-ready-offering-implementation-guide) for a list of Eligible Services.

ZDR on Claude for Enterprise gives enterprise customers the ability to use Claude Code with zero data retention and access administrative capabilities:

* Cost controls per user
* [Analytics](/docs/en/analytics) dashboard
* [Server-managed settings](/docs/en/server-managed-settings)
* Audit logs

ZDR for Claude Code on Claude for Enterprise applies only to Anthropic's direct platform. For Claude deployments on Amazon Bedrock, Google Cloud's Agent Platform, or Microsoft Foundry, refer to those platforms' data retention policies.

## ZDR scope

ZDR covers Claude Code inference on Claude for Enterprise.

> [!WARNING]
>
> ZDR is enabled on a per-organization basis. Each new organization requires ZDR to be enabled separately by your Anthropic account team. ZDR does not automatically apply to new organizations created under the same account. Contact your account team to enable ZDR for any new organizations.

### Route Claude Code traffic to your ZDR organization

ZDR applies to requests that authenticate into a ZDR-enabled organization. If a developer signs in to Claude Code with a personal account or with an API key from a different organization, those sessions are not covered. To require that developers' claude.ai logins belong to your ZDR organization, deploy the `forceLoginMethod` and `forceLoginOrgUUID` managed settings; see [Restrict login to your organization](/docs/en/authentication#restrict-login-to-your-organization), which also explains how these keys treat Claude Console logins.

### What ZDR covers

ZDR covers model inference calls made through Claude Code on Claude for Enterprise. When you use Claude Code in your terminal, the prompts you send and the responses Claude generates are not retained by Anthropic. This applies to every model available to your ZDR organization. Some models require data retention by default; see [Model availability under ZDR](#model-availability-under-zdr).

### What ZDR does not cover

ZDR does not extend to the following, even for organizations with ZDR enabled. Except where a row says otherwise, these features follow [standard data retention policies](/docs/en/data-usage#data-retention):

| Feature | Details |
| - | - |
| Chat | Chat conversations are not covered by ZDR, including on claude.ai, in Claude Desktop, and in the Claude mobile apps. |
| Cowork | Cowork sessions are not covered by ZDR. |
| Artifacts | Artifacts in chat conversations and Cowork sessions are not covered by ZDR, and are kept until deleted unless your organization sets a retention period for them. This includes [Claude Docs](https://support.claude.com/en/articles/16923645-get-started-with-claude-docs) and [Claude Sheets](https://support.claude.com/en/articles/18324300-get-started-with-claude-sheets). Artifacts are not available in Claude Code with ZDR. |
| Claude in Chrome | The [Claude in Chrome](https://support.claude.com/en/articles/13065128-claude-in-chrome-admin-controls) browser extension is not covered by ZDR. It is [not available in Claude Code](/docs/en/chrome#chrome-availability-with-hipaa-or-zero-data-retention) with ZDR, but members can still use it outside Claude Code where your organization allows it. |
| Claude Code Analytics | Does not store prompts or model responses, but collects productivity metadata such as account emails and usage statistics. Contribution metrics are not available for ZDR organizations; the [analytics dashboard](/docs/en/analytics) shows usage metrics only. |
| User and seat management | Administrative data such as account emails and seat assignments is retained under standard policies. |
| Third-party integrations | Data processed by third-party tools, MCP servers, or other external integrations is not covered by ZDR. Review those services' data handling practices independently. |

## Features disabled under ZDR

When ZDR is enabled for a Claude Code organization on Claude for Enterprise, certain features that require storing prompts or completions are automatically disabled at the backend level:

| Feature | Reason |
| - | - |
| [Cloud sessions](/docs/en/claude-code-on-the-web), including those started from the [Desktop app](/docs/en/desktop#cloud-sessions) | Requires server-side storage of session data, including conversation history with prompts and completions. |
| [Chat and Cowork unified](https://support.claude.com/en/articles/17444462-set-up-and-manage-the-new-unified-claude-experience-for-your-enterprise-organization) | Requires cloud sessions. |
| [Claude Tag](https://claude.com/docs/claude-tag) | Retains channel memory and session transcripts. |
| [Artifacts](/docs/en/artifacts) in Claude Code, including [Claude Docs](https://support.claude.com/en/articles/16923645-get-started-with-claude-docs) and [Claude Sheets](https://support.claude.com/en/articles/18324300-get-started-with-claude-sheets) | Requires storing their content on Anthropic-operated infrastructure. |
| Feedback submission (`/feedback`, `/bug`, `/share`) | Submitting feedback sends conversation data to Anthropic. |
| [Remote Control](/docs/en/remote-control) | Stores the session transcript on Anthropic servers to sync the conversation across devices. |

These features are blocked in the backend regardless of client-side display. If you see a disabled feature in the Claude Code terminal during startup, attempting to use it returns an error indicating the organization's policies do not allow that action.

Future features may also be disabled if they require storing prompts or completions.

### Model availability under ZDR

Claude Fable 5.2, Fable 5.1, and Fable 5 are [Covered Models](https://support.claude.com/en/articles/15425695-covered-models) that [require data retention](https://platform.claude.com/docs/en/manage-claude/api-and-data-retention#model-specific-data-retention-requirements) by default, and whether a ZDR organization or workspace can use them is governed by the Covered Models policies rather than by Claude Code. Where your organization can't use them, the models are either absent from the `/model` picker or shown as disabled, and the server rejects requests for them regardless of client configuration.

Claude Opus 5.6, the [default model](/docs/en/model-config#default-model-setting) on most plans, is also a Covered Model. It requires data retention unless Anthropic confirms that your organization is eligible to use it under ZDR for your own internal use and you accept any required terms. To check your eligibility, contact your Anthropic account team or see [Model-specific data retention requirements](https://platform.claude.com/docs/en/manage-claude/api-and-data-retention#model-specific-data-retention-requirements). Other models remain available under ZDR.

#### Switch to a model available under ZDR

If you see `In order to access this model, your organization or workspace must have data retention enabled.`, run `/model claude-opus-5-5` to switch to Opus 5.5. If the message returns, change the model [where you set it](/docs/en/model-config#setting-your-model). To choose the Opus version for your organization, see [Control the model users run on](/docs/en/model-config#control-the-model-users-run-on).

## Data retention for policy violations

Even with ZDR enabled, Anthropic may retain data where required by law or to address Usage Policy violations. If a session is flagged for a policy violation, Anthropic may retain the associated inputs and outputs for up to 2 years, consistent with Anthropic's standard ZDR policy.

## Request ZDR

To request ZDR for Claude Code on Claude for Enterprise, [contact sales](https://www.anthropic.com/contact-sales?utm_source=claude_code\&utm_medium=docs\&utm_content=zero_data_retention_request) or your Anthropic account team. Your account team will submit the request internally, and Anthropic will review and enable ZDR on your organization after confirming eligibility. All enablement actions are audit-logged.

If you are currently using ZDR for Claude Code via pay-as-you-go API keys, you can transition to Claude for Enterprise to gain access to administrative features while maintaining ZDR for Claude Code. Contact your account team to coordinate the migration.