# Use Claude Code with a screen reader
Source: https://code.claude.com/docs/en/accessibility

Set up Claude Code for screen readers such as VoiceOver and NVDA, plus settings for screen magnifiers, reduced motion, and colorblind-friendly themes.

Claude Code has a screen reader mode that replaces its visual terminal interface with plain, linear text. Instead of boxes, progress animations, and in-place redraws, Claude Code prints labeled lines that a screen reader such as VoiceOver or NVDA reads in order. You can hold a full conversation, approve tool permissions, and review output end to end.

Screen reader mode is opt-in. If you use a screen magnifier, reduced motion, or a colorblind-friendly theme instead of a screen reader, set `CLAUDE_CODE_ACCESSIBILITY`, `prefersReducedMotion`, or `theme` from the [Accessibility settings](#accessibility-settings) table. In VS Code, the extension's chat panel [works with your screen reader](/docs/en/vs-code-settings#use-a-screen-reader) without this mode, on Claude Code v2.1.236 or later.

## Turn on screen reader mode

Pick the method that matches how often you use a screen reader:

* For one session: run `claude --ax-screen-reader`.
* For sessions started from one shell: set the `CLAUDE_AX_SCREEN_READER` environment variable to `1`. In Bash or Zsh, run `export CLAUDE_AX_SCREEN_READER=1`. In PowerShell, run `$env:CLAUDE_AX_SCREEN_READER = "1"`. Add that line to your shell profile to keep it for future shells.
* For every session on the machine: add `"axScreenReader": true` to your user [settings file](/docs/en/settings). The setting applies in any terminal, including the VS Code integrated terminal.

If you combine methods, Claude Code applies the [`--ax-screen-reader`](/docs/en/cli-reference#cli-flags) flag over the [`CLAUDE_AX_SCREEN_READER`](/docs/en/env-vars#variables) environment variable, and the variable over the [`axScreenReader`](/docs/en/settings-reference#axscreenreader) setting.

If you use Claude Code over SSH, set the environment variable or setting on the remote machine where Claude Code runs.

The first line Claude Code prints confirms the mode: `[Screen Reader Mode: on via flag]`, `[Screen Reader Mode: on via env]`, or `[Screen Reader Mode: on via settings]`.

### Project settings can't turn on screen reader mode

The startup line `Screen reader mode is off: project settings can't turn it on` means the project asked for screen reader mode and nothing else turns it on. Claude Code ignores both the `axScreenReader` key and a `CLAUDE_AX_SCREEN_READER` value under `env` in the project's `.claude/settings.json` and `.claude/settings.local.json`, whatever their value.

* **To turn the mode on**: start Claude Code with `--ax-screen-reader`, set `CLAUDE_AX_SCREEN_READER` to `1` in your shell, or add `"axScreenReader": true` to your user [settings file](/docs/en/settings) and restart Claude Code. Once you turn the mode on, the [confirmation line](#turn-on-screen-reader-mode) appears at startup instead.
* **If you don't use a screen reader**: you don't need to do anything. To stop the line from appearing, add `"axScreenReader": false` to your user settings file, or remove the `axScreenReader` key and the `CLAUDE_AX_SCREEN_READER` variable from the project's settings files.

## Turn off screen reader mode

Reverse whichever method turned the mode on: start without the flag, unset the environment variable, or set `axScreenReader` to `false` in your user settings file. If you set `CLAUDE_AX_SCREEN_READER` to `0`, Claude Code keeps the mode off even when the setting is `true`.

## Accessibility settings

The table lists each accessibility option, whether you set it as a flag, an environment variable, or a setting, and what it changes.

| Option | Type | What it changes |
| :- | :- | :- |
| [`--ax-screen-reader`](/docs/en/cli-reference#cli-flags) | Flag | Screen reader mode for one session. |
| [`CLAUDE_AX_SCREEN_READER`](/docs/en/env-vars#variables) | Environment variable | Screen reader mode for sessions started from the shell where you set it. |
| [`axScreenReader`](/docs/en/settings-reference#axscreenreader) | Setting | Screen reader mode for every session when `true`. |
| [`CLAUDE_AX_STARTUP_QUIET_MS`](/docs/en/env-vars#variables) | Environment variable | How long Claude Code waits after the confirmation line before it draws the first prompt in screen reader mode. Requires Claude Code v2.1.217 or later. |
| [`CLAUDE_AX_PREPARK_MS`](/docs/en/env-vars#variables) | Environment variable | When you set it, how many milliseconds Claude Code holds the terminal cursor at the start of the current line before writing a new or changed line in screen reader mode. Requires Claude Code v2.1.233 or later. |
| [`CLAUDE_AX_ANNOUNCEMENT_HOLD_MS`](/docs/en/env-vars#variables) | Environment variable | How many milliseconds the screen stops updating after you approve a plan in screen reader mode, so your screen reader can announce the new permission mode. Requires Claude Code v2.1.288 or later. |
| [`CLAUDE_CODE_ACCESSIBILITY`](/docs/en/env-vars#variables) | Environment variable | A terminal cursor that stays visible for screen magnifiers such as macOS Zoom when you set it to `1`. The cursor follows the input caret and the highlighted row in menus and panels such as `/config` and `/plugin`. |
| [`prefersReducedMotion`](/docs/en/settings-reference#prefersreducedmotion) | Setting | Reduced or no spinners, shimmer, and other animations when `true`. |
| [`theme`](/docs/en/settings-reference#theme) | Setting | The interface colors, including the colorblind-friendly `dark-daltonized` and `light-daltonized` themes. You can also pick one with [`/theme`](/docs/en/commands#all-commands). |
| [`preferredNotifChannel`](/docs/en/settings-reference#preferrednotifchannel) | Setting | With the value `"terminal_bell"`, a terminal bell outside screen reader mode when Claude is waiting on you. |

## What your screen reader hears

In screen reader mode, Claude Code writes flat text:

* No box-drawing characters for the interface chrome
* No color-only cues
* No redraws of content that hasn't changed. Progress spinners render as static text
* Tables in Claude's replies read as `Header: value` sentences instead of a box-character grid
* Diffs read as plain text, line by line with `+` and `-` marking added and removed lines, so you can hear the proposed change in a file edit approval prompt before you answer it

Claude Code leaves everything it prints in your terminal's scrollback, so you can re-read earlier turns with your screen reader's review commands or your terminal's search. Claude Code ignores the [`tui` setting](/docs/en/settings-reference#tui) in screen reader mode. Apart from the attached background sessions listed under [Known limitations](#known-limitations), it prints scrolling text instead of [fullscreen rendering](/docs/en/fullscreen).

After Claude Code prints the [confirmation line](#turn-on-screen-reader-mode) at startup, it waits 3 seconds before it draws the prompt, so your screen reader can finish the line. Press any key to end the wait. To change the length of the wait, set [`CLAUDE_AX_STARTUP_QUIET_MS`](/docs/en/env-vars#variables).

Each message in the transcript starts with a label your screen reader announces, naming what it is: your messages, Claude's replies and thinking, tool activity, errors and warnings, and prompts. The labels are also searchable, so you can jump between sections of the transcript by searching your terminal's scrollback:

| Label | Meaning |
| :- | :- |
| `you:` | Your messages |
| `claude:` | Claude's replies |
| `thinking:` | Claude's thinking |
| `tool:` | Tool activity, such as a file edit or a command run |
| `tool error:` | A tool that failed |
| `error:` | An error in the conversation, such as a failed API request |
| `warning:` | A warning from Claude Code, such as a switch to a fallback model |
| `Permission Required:` | A permission prompt waiting for your answer |
| `Cost:` | The session cost summary when Claude Code exits, if your account [shows costs](/docs/en/costs) |

Claude Code keeps the terminal cursor on the input caret, so your screen reader's read-current-line command reads the prompt you're editing. As you type at the end of the input line, or press `Backspace` there, Claude Code writes only the characters that change. Your screen reader echoes only those characters.

When you delete a word or a line with one of the [text editing shortcuts](/docs/en/interactive-mode#text-editing), Claude Code announces the deleted text:

* Deleting words with `Ctrl+W` or `Alt+D`, or with `Option+Delete` on macOS or `Ctrl+Backspace` on Windows
* Deleting to the start of the line with `Ctrl+U` or `Cmd+Backspace`
* Deleting to the end of the line with `Ctrl+K`

When you cycle [permission modes](/docs/en/permission-modes) with `Shift+Tab`, Claude Code announces the permission mode you land on, such as `[plan mode on]` or `[accept edits on]`. Claude Code prints the announcement once and doesn't repeat it on later redraws.

### Read earlier output without losing your place

If your screen reader jumps back to the prompt while you're reading earlier output, it's following the terminal cursor. Claude Code moves the terminal cursor back to the prompt each time it writes new text.

To keep your place while you read, stop your screen reader from following the terminal cursor. In NVDA, press `NVDA+6` to stop the review cursor from following the terminal cursor. Press `NVDA+6` again to turn following back on.

### Jump between turns

Claude Code emits OSC 133 shell-integration markers at turn boundaries, so your terminal's jump-to-previous-prompt key moves between turns without reading through the whole transcript:

* iTerm2: Cmd+Shift+Up
* VS Code terminal: Ctrl+Up on Windows, Cmd+Up on macOS
* Windows Terminal: no key by default; bind the `scrollToMark` action in its settings
* Kitty and Ghostty: check the terminal's documentation for its jump-to-prompt key

macOS Terminal doesn't act on the markers, and Claude Code doesn't emit them in WezTerm. In those terminals, search the scrollback for the `you:` label instead.

## Answer menus and prompts

In screen reader mode, menus you'd normally navigate with the arrow keys, including permission prompts, become numbered lists. Claude Code announces each option as a numbered line, then a `Select with numbers` prompt that names the valid range. Type the number of the option you want and press Enter.

* Press Escape to cancel a menu whose prompt ends with `or Escape to cancel`.
* If you type a number that isn't on the list, Claude Code announces the valid range and lets you try again.

The [`/effort`](/docs/en/model-config#adjust-effort-level) selector, which is a slider outside screen reader mode, becomes the same kind of numbered list.

Yes-or-no prompts ask for a typed answer instead of a two-option menu. Answer `y` or `n` and press Enter. `yes` and `no` also work.

## Hear when Claude Code needs you

In screen reader mode, Claude Code rings the terminal bell when it needs your attention, so you don't have to keep checking the transcript. The bell rings when:

* Claude finishes a reply
* A prompt or dialog needs your answer, such as a permission prompt
* A tool that ran longer than 5 seconds finishes

The bell is your terminal's standard alert. To silence it, change the bell setting in your terminal application. Outside screen reader mode, set [`preferredNotifChannel`](/docs/en/settings-reference#preferrednotifchannel) to `"terminal_bell"` to get a [similar bell](/docs/en/terminal-config#get-a-terminal-bell-or-notification) when Claude is waiting on you.

## Known limitations

Some behaviors aren't adapted for screen reader mode:

* Screen reader mode doesn't turn on automatically when a screen reader is running.
* Claude Code doesn't announce a permission mode change you make with a command, such as entering [plan mode](/docs/en/permission-modes#analyze-before-you-edit-with-plan-mode) with `/plan`.
* Attaching to a [background session](/docs/en/agent-view) with `claude attach` or from agent view enters the terminal's alternate screen, which has no native scrollback. This is the [same behavior as other attached sessions](/docs/en/fullscreen). To get back out, press Left Arrow on an empty prompt, or Ctrl+Z if a dialog has focus.
* Claude Code announces costs in the summary it prints at exit, not per turn.
* Screen reader mode doesn't change [non-interactive mode](/docs/en/headless) with the `-p` flag. Non-interactive mode already writes plain text and remains an alternative for scripting.

## Report an issue

If something doesn't work with your screen reader, magnifier, or terminal, open an issue on the [Claude Code issue tracker](https://github.com/anthropics/claude-code/issues) and mention your assistive technology in the title. Include your operating system, terminal application, and assistive technology name and version in the report.