# Escalate hard decisions with the advisor tool
Source: https://code.claude.com/docs/en/advisor

Pair your main model with a stronger advisor model that Claude consults at key moments during a task.

> [!NOTE]
>
> The advisor tool is deprecated and requires the Anthropic API, [Claude Platform on AWS](/docs/en/claude-platform-on-aws), or [Claude Models on Google Cloud (Anthropic managed)](/docs/en/claude-models-on-google-cloud-anthropic-managed). On Claude Platform on AWS or Claude Models on Google Cloud (Anthropic managed), it requires Claude Code v2.1.300 or later. It isn't available on Amazon Bedrock, Google Cloud's Agent Platform, or Microsoft Foundry. Behavior, pricing, and availability may change.

The advisor tool lets Claude consult a second, typically stronger model at key moments during a task, such as before committing to an approach, when stuck on a recurring error, or before declaring a task complete. The advisor receives the full conversation, including every tool call and result, and returns guidance that Claude applies before continuing.

> [!WARNING]
>
> The advisor in Claude Code is deprecated and turns off on these dates:
>
> * **Claude subscriptions and Anthropic Console accounts**: January 5, 2027 UTC, or January 20, 2027 UTC for Enterprise organizations billed through AWS Marketplace
> * **Claude Platform on AWS and Claude Models on Google Cloud (Anthropic managed)**: January 20, 2027 UTC with Claude Code v2.1.353 or later. To stop using the advisor on an earlier version, [turn it off yourself](#turn-the-advisor-off).
>
> Claude Code has been optimized to run without Advisor, so we recommend choosing a single strong model with [`/model`](/docs/en/model-config#setting-your-model) instead. To keep using the advisor after it turns off, see [Enable the advisor](#enable-the-advisor).

The advisor runs server-side on Anthropic's infrastructure as a [server tool](https://platform.claude.com/docs/en/agents-and-tools/tool-use/advisor-tool), available to both subscription and API-billed accounts. You choose which model acts as the advisor, and Claude decides when to call it.

This page covers how to enable the advisor, which model pairings are accepted, what Claude shows during a consultation, and how advisor usage is billed.

## When to use the advisor

The advisor fits long, multi-step tasks where most turns are routine but plan quality determines the outcome. Examples include large refactors, debugging sessions where an error keeps recurring, and tasks you want independently checked before Claude declares them done.

It adds less value on short tasks where there is little to plan, or on work where every turn needs the strongest model. For those, [switch the main model](/docs/en/model-config#setting-your-model) instead, or see [how the advisor compares with opusplan and subagents](#compare-with-related-features) for other ways to get a second opinion.

## Enable the advisor

To use the advisor after it turns off in January 2027, set the [`CLAUDE_CODE_ENABLE_DEPRECATED_ADVISOR`](/docs/en/env-vars#variables) environment variable to `1`, then restart Claude Code. The variable requires Claude Code v2.1.353 or later. For cloud sessions, add the variable to your [cloud environment's variables](/docs/en/cloud-environments#set-environment-variables) and start a new session. For a [shared environment](/docs/en/cloud-environments#organization-shared-environments), ask an Owner of your organization to add it.

You can set the advisor model in three ways:

* **`/advisor` command**: set or change the advisor mid-session and save it as your default
* **`advisorModel` setting**: configure a persistent default in your [settings file](/docs/en/settings)
* **`--advisor` flag**: set the advisor for a single session at launch

The advisor requires a main model that [supports it](#choose-an-advisor-model). To stop using the advisor, see [Turn the advisor off](#turn-the-advisor-off).

On some plans, Fable as the advisor also needs your [consent to bill Fable usage to usage credits](/docs/en/model-config#fable-and-usage-credits). For what happens before you have given that consent, see [Fable advisor and usage credits](#fable-advisor-and-usage-credits).

### Use the `/advisor` command

Run `/advisor` without arguments to open a picker listing the available advisor models, or pass the model directly:

```
/advisor opus
```

The command confirms with `Advisor set to` followed by the advisor model name. Your selection is saved to `advisorModel` in your user settings and persists across sessions, except in the cases the [`advisorModel` entry](/docs/en/settings-reference#advisormodel) lists as applying to the current session only.

The command also works where there is no terminal picker: in [non-interactive mode](/docs/en/headless) with `-p`, in the Agent SDK, in the desktop app, and over [Remote Control](/docs/en/remote-control). On those surfaces:

* Run `/advisor` with a model, such as `/advisor opus`, to set it.
* Run `/advisor off` to turn it off.

Claude Code doesn't invoke a saved advisor that an [`availableModels`](/docs/en/model-config#restrict-model-selection) allowlist in your settings excludes. To use the advisor, pick an allowed model with `/advisor`.

To use an advisor that your current main model doesn't support, switch to a [compatible main model](#choose-an-advisor-model) with [`/model`](/docs/en/model-config#setting-your-model). If you switch mid-conversation, run `/compact` or `/clear` to make sure the advisor applies.

### Set `advisorModel` in settings

To configure the advisor as a default without opening a session, set it in your settings file:

```json theme={null}
{
  "advisorModel": "opus"
}
```

### Use the `--advisor` flag

To set the advisor for a single session without changing your saved setting, launch with the flag:

```bash theme={null}
claude --advisor opus
```

Claude Code uses the flag instead of the `advisorModel` setting for that session. It doesn't list `--advisor` in `claude --help`. Claude Code exits with an error at launch if:

* The session's main model doesn't support the advisor
* The requested model, such as Haiku 4.5, can't act as an advisor
* An [`availableModels`](/docs/en/model-config#restrict-model-selection) allowlist excludes the requested model
* You requested Fable and your account still requires the [usage-credits consent](#fable-advisor-and-usage-credits)

If you start a [background session](/docs/en/agent-view) with `--advisor` and one of these applies, Claude Code starts the session without the advisor instead of exiting.

If the model you pass can act as an advisor but [ranks below your main model](#choose-an-advisor-model), the session starts whether or not it's a background session. Your main model then runs without the advisor.

## Choose an advisor model

Claude Code ranks models by capability for the advisor role, and an advisor must rank at or above your session's main model. Rows run from the lowest-ranked main model to the highest:

| Main model | Accepted advisors |
| - | - |
| Haiku 4.5 | Fable, Opus, Sonnet, Haiku 5.5 |
| Sonnet 4.6 | Fable, Opus, Sonnet, Haiku 5.5 |
| Opus 4.6 | Fable, Opus, Sonnet 5 or later, Haiku 5.5 |
| Sonnet 5 or Haiku 5.5 | Fable, Opus 4.7 or later, Sonnet 5 or later, Haiku 5.5 |
| Opus 4.7 or Opus 4.8 | Fable, Opus 4.7 or later, Sonnet 5.5 or later |
| Sonnet 5.5 | Fable, Opus 5 or later, Sonnet 5.5 or later |
| Sonnet 5.6 | Fable, Opus 5 or later, Sonnet 5.6 |
| Opus 5 or later | Fable, Opus 5 or later |
| Fable 5 | Fable 5.2, Fable 5.1, or Fable 5 |
| Fable 5.1 | Fable 5.2 or Fable 5.1 |
| Fable 5.2 | Fable 5.2 |

Fable 5.2 requires Claude Code v2.1.321 or later, and Fable 5.1 requires v2.1.257 or later. Fable models require [Fable access](/docs/en/model-config#work-with-fable). Sonnet 5.5 as the advisor for an Opus 4.7 or Opus 4.8 main model requires Claude Code v2.1.287 or later. Haiku 5.5 as the main model or as the advisor requires Claude Code v2.1.293 or later.

Set the advisor as `fable`, `opus`, or `sonnet`. These aliases resolve to Claude Code's [default version](/docs/en/model-config#model-aliases) for each model family. You can also pass a full model ID such as `claude-opus-5-5` or `claude-haiku-5-5`. Haiku 4.5 can call the advisor but can't act as one.

Subagents inherit the configured advisor and apply the same pairing check against their own model.

Claude Code validates the pairing before sending a request, and the API validates it again:

* For an advisor that ranks below the main model, Claude Code doesn't attach it to the main model's requests. The `/advisor` command output and a notification show this; see [Advisor is less capable than the current main model](/docs/en/errors#advisor-is-less-capable-than-the-current-main-model). Subagents whose own model satisfies the pairing may still use the advisor.
* If the API refuses the pairing of an advisor that Claude Code attached, Claude Code resends that request without the advisor. The conversation continues without one, so you see no error and get no advisor calls. If you then pick a different advisor with `/advisor`, it takes effect after `/clear` or `/compact` and in new sessions.
* If the main model or the advisor is a model Claude Code does not recognize, the advisor is not attached.

### Fable advisor and usage credits

On some plans, Fable usage bills to usage credits, and Fable as the advisor bills the same way. If your account requires the [consent to bill Fable usage to usage credits](/docs/en/model-config#fable-and-usage-credits), accept it before you use Fable as the advisor.

Before you have accepted it, Claude Code doesn't save Fable as the advisor when you type `/advisor fable` or pick Fable in the `/advisor` picker. The picker points you to `/model fable` instead. With Fable already saved as your `advisorModel`, Claude Code sends requests without the advisor.

To accept the consent, run `/model fable` and choose to continue on Fable. Claude Code records the consent and [saves Fable as your selected model](/docs/en/model-config#default-model-setting). Then select Fable as the advisor.

### Common model pairings

Any accepted pairing works. These combinations balance cost against capability in different ways:

| Pairing | When to use |
| - | - |
| Sonnet main + Opus advisor | Sonnet handles routine work and escalates planning, ambiguous failures, and completion checks to Opus |
| Sonnet main + Fable advisor | Fable guidance at decision points without running Fable throughout. Requires Fable access |
| Haiku main + Opus advisor | Lowest-cost main model with strong planning. Expect higher cost than Haiku alone but lower than switching the main model to Sonnet or Opus |
| Opus main + Opus advisor | A second Opus reviews the first. Useful for high-stakes tasks where an independent check matters more than cost |
| Fable main + Fable advisor | Highest-capability pairing when Fable is available. Claude Code doesn't apply an Opus or Sonnet advisor to a Fable main model |
| Sonnet main + Sonnet advisor | A lower-cost second opinion for catching routine oversights |

## When Claude consults the advisor

Claude decides when to call the advisor. It tends to consult before committing to an approach, when an error keeps recurring, and before declaring a task done, but the timing is model-driven rather than rule-based.

You can ask for a consultation in your prompt the same way you would request any tool, for example `consult the advisor before you continue`. There is no setting to cap or force advisor calls; if you want Claude to consult more or less often during a task, say so in your instructions.

## What you see during a session

When Claude calls the advisor, the transcript shows an `Advising` line with the advisor model name while the call is in progress. When the result returns, the line reports whether the advisor gave guidance:

* **Reviewed**: the line confirms that the advisor has reviewed the conversation. When the advisor returned readable guidance, press `Ctrl+O` to read it.
* **Declined**: the line reads `Advisor declined to advise on this request`. If the advisor gave a reason, press `Ctrl+O` to read it.
* **Unavailable**: the advisor call failed, and the line reads `Advisor unavailable (<error_code>)`, where `<error_code>` is the code the call returned.

Claude generally follows the advisor's guidance, but adapts when its own evidence contradicts a specific claim: if a recommended step fails when tried, or the file contents contradict the advice, Claude surfaces the conflict rather than following the guidance unconditionally.

The advisor always receives the full conversation, and Claude controls the timing. For more control or a different configuration, see [how the advisor compares with subagents and opusplan](#compare-with-related-features).

## Cost

When Claude calls the advisor, the advisor model reads the conversation, so each call consumes tokens at the advisor model's rates in addition to your main model's usage. How those advisor tokens are billed depends on your account type:

* **API billing**: advisor tokens are billed at the advisor model's input and output rates
* **Subscription plans**: advisor usage counts toward your plan's usage limits, except that a Fable advisor bills to [usage credits](/docs/en/model-config#fable-and-usage-credits) on plans where Fable usage does

For how a Fable advisor works with usage credits, see [Fable advisor and usage credits](#fable-advisor-and-usage-credits).

Claude calls the advisor at decision points rather than on every turn, so pairing a faster main model with a stronger advisor typically costs less than running the stronger model throughout. Advisor usage counts toward the session totals shown by [`/usage`](/docs/en/costs#track-your-costs).

For how advisor tokens are reported in API responses, see [Usage and billing](https://platform.claude.com/docs/en/agents-and-tools/tool-use/advisor-tool#usage-and-billing) in the Claude API documentation.

## Impact on prompt caching

Enabling or disabling the advisor mid-session does not invalidate your main model's [prompt cache](/docs/en/prompt-caching). Unlike [switching models](/docs/en/prompt-caching#switching-models), toggling `/advisor` keeps the cached prefix intact, and the advisor's returned guidance is cached as part of the transcript on later turns.

The advisor model's own read of the conversation is not cached. Each advisor call processes the full transcript anew, with no reuse between calls.

## Requirements

* **Provider**: the Anthropic API, [Claude Platform on AWS](/docs/en/claude-platform-on-aws), or [Claude Models on Google Cloud (Anthropic managed)](/docs/en/claude-models-on-google-cloud-anthropic-managed), not Amazon Bedrock, Google Cloud's Agent Platform, or Microsoft Foundry. On Claude Platform on AWS or Claude Models on Google Cloud (Anthropic managed), the advisor requires Claude Code v2.1.300 or later.
* **LLM gateway**: through an [LLM gateway](/docs/en/llm-gateway) configured with `ANTHROPIC_BASE_URL`, availability depends on whether the gateway forwards the request intact to the Anthropic API. If the gateway or its upstream doesn't recognize the advisor tool, see [Automatic retry and error forwarding](/docs/en/llm-gateway-protocol#automatic-retry-and-error-forwarding) for how Claude Code responds.
* **Supported main model**: Fable, Opus 4.6 or later, Sonnet 4.6 or later, Haiku 4.5, or Haiku 5.5. See [Choose an advisor model](#choose-an-advisor-model) for which advisors each accepts.
* **Feature-flag fetching**: unless you're on Claude Platform on AWS or Claude Models on Google Cloud (Anthropic managed), the advisor needs a feature flag fetched from Anthropic. A session with a variable that turns fetching off, such as `DISABLE_TELEMETRY`, doesn't have that flag. To check your session, see [which sessions skip the fetch or start without the flag](/docs/en/env-vars#features-that-need-feature-flag-fetching). To use the advisor on the Anthropic API without the flag, set [`CLAUDE_CODE_ENABLE_DEPRECATED_ADVISOR=1`](/docs/en/env-vars#variables).

## Turn the advisor off

To stop using the advisor, run `/advisor off` or choose **No advisor** in the `/advisor` picker:

```
/advisor off
```

To disable the advisor tool entirely, set `CLAUDE_CODE_DISABLE_ADVISOR_TOOL=1`. The `/advisor` command becomes unavailable and any configured `advisorModel` is ignored. The `--advisor` flag is accepted but has no effect. See [Environment variables](/docs/en/env-vars).

## Compare with related features

The advisor is one of several ways to combine model strengths. Pick based on when you want a second model involved.

| Approach | When the stronger model runs | How it starts |
| - | - | - |
| Advisor tool | At decision points mid-task | Claude calls it when it needs guidance |
| [`opusplan`](/docs/en/model-config#opusplan-model-setting) | During plan mode, within [`opusplan` limits](/docs/en/model-config#opusplan-model-setting), then switches to Sonnet for execution | You enter plan mode |
| [Subagents](/docs/en/sub-agents#choose-a-model) with `model` set | For the entire delegated subtask | Claude delegates, or you invoke the subagent |
| [`/model`](/docs/en/model-config#setting-your-model) | From the next request onward | You switch models |

## See also

* [Model configuration](/docs/en/model-config): switch models, set effort levels, and use `opusplan`
* [Manage costs effectively](/docs/en/costs): track token usage across models
* [Advisor tool in the Claude API](https://platform.claude.com/docs/en/agents-and-tools/tool-use/advisor-tool): understand the underlying server tool, or use it directly from the Messages API
* [The advisor strategy](https://claude.com/blog/the-advisor-strategy): why pairing a fast main model with a stronger advisor works