# Channels reference
Source: https://code.claude.com/docs/en/channels-reference

Build an MCP server that pushes webhooks, alerts, and chat messages into a Claude Code session. Reference for the channel contract: capability declaration, notification events, reply tools, sender gating, and permission relay.

> [!NOTE]
>
> Channels are in [research preview](/docs/en/channels#research-preview). Team and Enterprise organizations must [explicitly enable them](/docs/en/channels#enterprise-controls).

A channel is an MCP server that pushes events into a Claude Code session so Claude can react to things happening outside the terminal.

You can build a one-way or two-way channel. One-way channels forward alerts, webhooks, or monitoring events for Claude to act on. Two-way channels like chat bridges also [expose a reply tool](#expose-a-reply-tool) so Claude can send messages back. A channel with a trusted sender path can also opt in to [relay permission prompts](#relay-permission-prompts) so you can approve or deny tool use remotely.

This page covers:

* [Overview](#overview): how channels work
* [What you need](#what-you-need): requirements and general steps
* [Example: build a webhook receiver](#example-build-a-webhook-receiver): a minimal one-way walkthrough
* [Server options](#server-options): the constructor fields
* [Notification format](#notification-format): the event payload and delivery behavior
* [Expose a reply tool](#expose-a-reply-tool): let Claude send messages back
* [Gate inbound messages](#gate-inbound-messages): sender checks to prevent prompt injection
* [Relay permission prompts](#relay-permission-prompts): forward tool approval prompts to remote channels

To use an existing channel instead of building one, see [Channels](/docs/en/channels). Telegram, Discord, iMessage, and fakechat are included in the research preview.

## Overview

A channel is an [MCP](https://modelcontextprotocol.io) server that runs on the same machine as Claude Code. Claude Code spawns it as a subprocess and communicates over stdio. Your channel server is the bridge between external systems and the Claude Code session:

* **Chat platforms** (Telegram, Discord): your plugin runs locally and polls the platform's API for new messages. When someone DMs your bot, the plugin receives the message and forwards it to Claude. No URL to expose.
* **Webhooks** (CI, monitoring): your server listens on a local HTTP port. External systems POST to that port, and your server pushes the payload to Claude.

![Architecture diagram showing external systems connecting to your local channel server, which communicates with Claude Code over stdio](https://mintcdn.com/claude-code/9FG0ZKj9uKYiHmbi/images/channel-architecture.svg?fit=max\&auto=format\&n=9FG0ZKj9uKYiHmbi\&q=85\&s=9a037b7da80184ae49015c0256b21a1f)

## What you need

The only hard requirement is the [`@modelcontextprotocol/sdk`](https://www.npmjs.com/package/@modelcontextprotocol/sdk) package and a Node.js-compatible runtime. [Bun](https://bun.sh), [Node](https://nodejs.org), and [Deno](https://deno.com) all work.

Your server needs to:

1. Declare the `claude/channel` capability so Claude Code registers a notification listener
2. Emit `notifications/claude/channel` events when something happens
3. Connect over [stdio transport](https://modelcontextprotocol.io/docs/concepts/transports#standard-io)

The [Server options](#server-options) and [Notification format](#notification-format) sections cover each of these in detail. See [Example: build a webhook receiver](#example-build-a-webhook-receiver) for a full walkthrough.

During the research preview, custom channels aren't on the [approved allowlist](/docs/en/channels#supported-channels). Use `--dangerously-load-development-channels` to test locally. See [Test during the research preview](#test-during-the-research-preview) for details.

## Example: build a webhook receiver

This walkthrough builds a single-file server that listens for HTTP requests and forwards them into your Claude Code session. By the end, anything on your machine that can send an HTTP POST, like a CI pipeline, a monitoring alert, or a `curl` command, can push events to Claude.

This example uses [Bun](https://bun.sh) as the runtime for its built-in HTTP server and TypeScript support. You can use [Node](https://nodejs.org) or [Deno](https://deno.com) instead; the only requirement is the [MCP SDK](https://www.npmjs.com/package/@modelcontextprotocol/sdk).

**1. Create the project**

The [permission relay](#relay-permission-prompts) examples import `zod` directly, so it installs alongside the MCP SDK. Create a new directory and install both:

```bash theme={null}
mkdir webhook-channel && cd webhook-channel
bun add @modelcontextprotocol/sdk zod
```

**2. Write the channel server**

Create a file called `webhook.ts`. This is your entire channel server: it connects to Claude Code over stdio, and it listens for HTTP POSTs on port 8788. When a POST arrives, it pushes the body to Claude as a channel event.

```ts title="webhook.ts" theme={null}
#!/usr/bin/env bun
import { Server } from '@modelcontextprotocol/sdk/server/index.js'
import { StdioServerTransport } from '@modelcontextprotocol/sdk/server/stdio.js'

// Create the MCP server and declare it as a channel
const mcp = new Server(
  { name: 'webhook', version: '0.0.1' },
  {
    // this key is what makes it a channel — Claude Code registers a listener for it
    capabilities: { experimental: { 'claude/channel': {} } },
    // Claude Code delivers this to Claude as context when the server connects, so it knows how to handle these events
    instructions: 'Events from the webhook channel arrive as <channel source="webhook" ...>. They are one-way: read them and act, no reply expected.',
  },
)

// Connect to Claude Code over stdio (Claude Code spawns this process)
await mcp.connect(new StdioServerTransport())

// Start an HTTP server that forwards POSTs to Claude
Bun.serve({
  port: 8788,  // any open port works
  // blocks other machines; the fetch handler below blocks web pages on this one
  hostname: '127.0.0.1',
  async fetch(req) {
    // a web page on this machine can reach this port too: browsers put Origin on a POST or a
    // cross-site read, and DNS rebinding leaves a Host that isn't local, so refuse either
    const local = /^(localhost|127\.0\.0\.1)(:\d+)?$/i.test(req.headers.get('host') ?? '')
    if (!local || req.headers.has('origin')) return new Response('forbidden', { status: 403 })
    if (req.method !== 'POST') return new Response('POST only', { status: 405 })
    const body = await req.text()
    await mcp.notification({
      method: 'notifications/claude/channel',
      params: {
        content: body,  // becomes the body of the <channel> tag
        // each key becomes a tag attribute, e.g. <channel path="/" method="POST">
        meta: { path: new URL(req.url).pathname, method: req.method },
      },
    })
    return new Response('ok')
  },
})
```

The file configures the server, connects over stdio, and starts an HTTP listener, in that order:

* **Server configuration**: creates the MCP server with `claude/channel` in its capabilities, which is what tells Claude Code this is a channel. Claude Code delivers the [`instructions`](#server-options) string to Claude as context when the server connects: tell Claude what events to expect, whether to reply, and how to route replies if it should.
* **Stdio connection**: connects to Claude Code over stdin/stdout. This is standard for any [MCP server](https://modelcontextprotocol.io/docs/concepts/transports#standard-io).
* **HTTP listener**: starts a local web server on port 8788. Each POST body gets forwarded to Claude as a channel event via `mcp.notification()`, unless its `Host` isn't `localhost` or `127.0.0.1`, or it carries an `Origin` header. The `content` becomes the event body, and each `meta` entry becomes an attribute on the `<channel>` tag.

  The listener needs access to the `mcp` instance, so it runs in the same process. You could split it into separate modules for a larger project.

**3. Register your server with Claude Code**

Add the server to your MCP config so Claude Code knows how to start it. For a project-level `.mcp.json` in the same directory, use a relative path. For user-level config in `~/.claude.json`, use the full absolute path so the server can be found from any project:

```json title=".mcp.json" theme={null}
{
  "mcpServers": {
    "webhook": { "command": "bun", "args": ["./webhook.ts"] }
  }
}
```

Claude Code reads your MCP config at startup and spawns each server as a subprocess.

**4. Start a session with the channel**

During the research preview, custom channels aren't on the allowlist, so start Claude Code with the development flag:

```bash theme={null}
claude --dangerously-load-development-channels server:webhook
```

Before the session opens, answer these dialogs, which appear in this order:

* **Folder trust**: appears when you haven't [trusted this folder](/docs/en/permissions#project-allow-rules-and-workspace-trust) or one above it. Select the option that starts with **Yes**.
* **Project server consent**: appears the first time you start a session after adding the server to a project-level `.mcp.json` file. The dialog reports "New MCP server found in this project: webhook". Select **Use this MCP server**.
* **Development channels warning**: lists the development channels you're loading. Select **I am using this for local development** to continue, or **Exit** to quit.

After you accept, Claude Code spawns your `webhook.ts` as a subprocess, and the HTTP listener starts automatically on the port you configured, 8788 in this example. You don't need to run the server yourself.

A dim notice below the startup banner lists the channels you passed: `Channels (experimental) messages from server:webhook inject directly in this session · restart without --dangerously-load-development-channels to stop`.

If you see "blocked by org policy," your organization admin needs to [enable channels](/docs/en/channels#enterprise-controls) first.

**5. Send a test event**

In a separate terminal, simulate a webhook by sending an HTTP POST with a message to your server. This example sends a CI failure alert to port 8788 (or whichever port you configured):

```bash theme={null}
curl -X POST localhost:8788 -d "build failed on main: https://ci.example.com/run/1234"
```

The payload arrives in Claude's context as a `<channel>` tag:

```text theme={null}
<channel source="webhook" path="/" method="POST">
build failed on main: https://ci.example.com/run/1234
</channel>
```

Your terminal renders the event as a one-line summary, `← webhook: build failed on main: https://ci.example.com/run/1234`, rather than the raw tag. You'll then see Claude start responding: reading files, running commands, or whatever the message calls for. This is a one-way channel, so Claude acts in your session but doesn't send anything back through the webhook. To add replies, see [Expose a reply tool](#expose-a-reply-tool).

If the event doesn't arrive, the diagnosis depends on what `curl` returned:

* **`curl` succeeds but nothing reaches Claude**: run `/mcp` in your session to check the server's status. A `failed` status usually means a dependency or import error in your server file. To see the stderr trace, restart with `claude --debug --dangerously-load-development-channels server:webhook` and check the debug log at `~/.claude/debug/<session-id>.txt`.
* **`curl` fails with "connection refused"**: the port is either not bound yet or a stale process from an earlier run is holding it. `lsof -i :<port>` shows what's listening; `kill` the stale process before restarting your session.
* **`curl` prints `forbidden`**: the server accepts only a `Host` of `localhost` or `127.0.0.1` and no `Origin` header. Send the request to `localhost` on your port, with no `Origin` header.

## Test during the research preview

During the research preview, every channel must be on the [approved allowlist](/docs/en/channels#research-preview) to register. The development flag bypasses the allowlist for specific entries after a confirmation prompt. This example shows both entry types:

```bash theme={null}
# Testing a plugin you're developing
claude --dangerously-load-development-channels plugin:yourplugin@yourmarketplace

# Testing a bare .mcp.json server (no plugin wrapper yet)
claude --dangerously-load-development-channels server:webhook
```

Run the development flag in an interactive session, where Claude Code can show the confirmation prompt. If you pass it in non-interactive mode with `-p` or through the Agent SDK, Claude Code ignores the flag and the channel doesn't register.

The bypass is per-entry. Combining this flag with `--channels` doesn't extend the bypass to the `--channels` entries. During the research preview, your channel isn't on the approved allowlist, so it stays on the development flag while you build and test.

> [!NOTE]
>
> This flag skips the allowlist only. The `channelsEnabled` organization policy still applies. Don't use it to run channels from untrusted sources.

## Server options

A channel sets these options in the [`Server`](https://modelcontextprotocol.io/docs/learn/server-concepts) constructor. The `instructions` and `capabilities.tools` fields are [standard MCP](https://modelcontextprotocol.io/docs/learn/server-concepts); `capabilities.experimental['claude/channel']` and `capabilities.experimental['claude/channel/permission']` are the channel-specific additions:

| Field | Type | Description |
| :- | :- | :- |
| `capabilities.experimental['claude/channel']` | `object` | Required. Always `{}`. Presence registers the notification listener. |
| `capabilities.experimental['claude/channel/permission']` | `object` or `false` | Optional. Set it to `{}` to declare that this channel can receive permission relay requests. When declared, Claude Code forwards tool approval prompts to your channel so you can approve or deny them remotely. To opt out, omit the key or set it to `false`. Before v2.1.234, Claude Code treated `false` as declared. See [Relay permission prompts](#relay-permission-prompts). |
| `capabilities.tools` | `object` | Two-way only. Always `{}`. Standard MCP tool capability. See [Expose a reply tool](#expose-a-reply-tool). |
| `instructions` | `string` | Recommended. Claude Code delivers it to Claude as context when the server connects. Tell Claude what events to expect, what the `<channel>` tag attributes mean, whether to reply, and if so which tool to use and which attribute to pass back (like `chat_id`). |

To create a one-way channel, omit `capabilities.tools`. This example shows a two-way setup with the channel capability, tools, and instructions set:

```ts theme={null}
import { Server } from '@modelcontextprotocol/sdk/server/index.js'

const mcp = new Server(
  { name: 'your-channel', version: '0.0.1' },
  {
    capabilities: {
      experimental: { 'claude/channel': {} },  // registers the channel listener
      tools: {},  // omit for one-way channels
    },
    // Claude Code delivers this to Claude as context when the server connects, so it knows how to handle your events
    instructions: 'Messages arrive as <channel source="your-channel" ...>. Reply with the reply tool.',
  },
)
```

## Notification format

Your server emits `notifications/claude/channel` with two params:

| Field | Type | Description |
| :- | :- | :- |
| `content` | `string` | The event body. Delivered as the body of the `<channel>` tag. |
| `meta` | `Record<string, string>` | Optional. Each entry becomes an attribute on the `<channel>` tag for routing context like chat ID, sender name, or alert severity. Keys must be identifiers: letters, digits, and underscores only. Keys containing hyphens or other characters are silently dropped. |

Your server pushes events by calling `mcp.notification()` on the `Server` instance. This example pushes a CI failure alert with two meta keys:

```ts theme={null}
await mcp.notification({
  method: 'notifications/claude/channel',
  params: {
    content: 'build failed on main: https://ci.example.com/run/1234',
    meta: { severity: 'high', run_id: '1234' },
  },
})
```

The event arrives in Claude's context wrapped in a `<channel>` tag. The `source` attribute is set automatically from your server's configured name:

```text theme={null}
<channel source="your-channel" severity="high" run_id="1234">
build failed on main: https://ci.example.com/run/1234
</channel>
```

Claude Code doesn't acknowledge notifications. The `await` on `mcp.notification()` resolves when the message is written to the transport, not when Claude has processed it. If the session hasn't loaded your server as a channel, or the organization policy blocks it, Claude Code drops the events silently and returns no error to your server.

If you need delivery confirmation, track event state in your server and expose a [reply tool](#expose-a-reply-tool) that Claude can call to report status back.

Events queue into the session and are processed in order. If several notifications arrive while Claude is busy, they're delivered together on the next turn and Claude handles them as a group. To process independent event streams concurrently, run separate sessions.

## Expose a reply tool

If your channel is two-way, like a chat bridge rather than an alert forwarder, expose a standard [MCP tool](https://modelcontextprotocol.io/docs/concepts/tools) that Claude can call to send messages back. A reply tool has three components:

1. A `tools: {}` entry in your `Server` constructor capabilities so Claude Code discovers the tool
2. Tool handlers that define the tool's schema and implement the send logic
3. An `instructions` string in your `Server` constructor that tells Claude when and how to call the tool

To add these to the [webhook receiver above](#example-build-a-webhook-receiver):

**1. Enable tool discovery**

In your `Server` constructor in `webhook.ts`, add `tools: {}` to the capabilities so Claude Code knows your server offers tools:

```ts theme={null}
capabilities: {
  experimental: { 'claude/channel': {} },
  tools: {},  // enables tool discovery
},
```

**2. Register the reply tool**

Add the following to `webhook.ts`. The `import` goes at the top of the file with your other imports; the two handlers go between the `Server` constructor and `mcp.connect()`. This registers a `reply` tool that Claude can call with a `chat_id` and `text`:

```ts theme={null}
// Add this import at the top of webhook.ts
import { ListToolsRequestSchema, CallToolRequestSchema } from '@modelcontextprotocol/sdk/types.js'

// Claude queries this at startup to discover what tools your server offers
mcp.setRequestHandler(ListToolsRequestSchema, async () => ({
  tools: [{
    name: 'reply',
    description: 'Send a message back over this channel',
    // inputSchema tells Claude what arguments to pass
    inputSchema: {
      type: 'object',
      properties: {
        chat_id: { type: 'string', description: 'The conversation to reply in' },
        text: { type: 'string', description: 'The message to send' },
      },
      required: ['chat_id', 'text'],
    },
  }],
}))

// Claude calls this when it wants to invoke a tool
mcp.setRequestHandler(CallToolRequestSchema, async req => {
  if (req.params.name === 'reply') {
    const { chat_id, text } = req.params.arguments as { chat_id: string; text: string }
    // send() is your outbound: POST to your chat platform, or for local
    // testing the SSE broadcast shown in the full example below.
    send(`Reply to ${chat_id}: ${text}`)
    return { content: [{ type: 'text', text: 'sent' }] }
  }
  throw new Error(`unknown tool: ${req.params.name}`)
})
```

**3. Update the instructions**

Update the `instructions` string in your `Server` constructor so Claude knows to route replies back through the tool. This example tells Claude to pass `chat_id` from the inbound tag:

```ts theme={null}
instructions: 'Messages arrive as <channel source="webhook" chat_id="...">. Reply with the reply tool, passing the chat_id from the tag.'
```

Here's the complete `webhook.ts` with two-way support. Outbound replies stream over `GET /events` using [Server-Sent Events](https://developer.mozilla.org/en-US/docs/Web/API/Server-sent_events) (SSE), so `curl -N localhost:8788/events` can watch them live; inbound chat arrives on `POST /`:

```ts title="Full webhook.ts with reply tool" expandable theme={null}
#!/usr/bin/env bun
import { Server } from '@modelcontextprotocol/sdk/server/index.js'
import { StdioServerTransport } from '@modelcontextprotocol/sdk/server/stdio.js'
import { ListToolsRequestSchema, CallToolRequestSchema } from '@modelcontextprotocol/sdk/types.js'

// --- Outbound: write to any curl -N listeners on /events --------------------
// A real bridge would POST to your chat platform instead.
const listeners = new Set<(chunk: string) => void>()
function send(text: string) {
  const chunk = text.split('\n').map(l => `data: ${l}\n`).join('') + '\n'
  for (const emit of listeners) emit(chunk)
}

const mcp = new Server(
  { name: 'webhook', version: '0.0.1' },
  {
    capabilities: {
      experimental: { 'claude/channel': {} },
      tools: {},
    },
    instructions: 'Messages arrive as <channel source="webhook" chat_id="...">. Reply with the reply tool, passing the chat_id from the tag.',
  },
)

mcp.setRequestHandler(ListToolsRequestSchema, async () => ({
  tools: [{
    name: 'reply',
    description: 'Send a message back over this channel',
    inputSchema: {
      type: 'object',
      properties: {
        chat_id: { type: 'string', description: 'The conversation to reply in' },
        text: { type: 'string', description: 'The message to send' },
      },
      required: ['chat_id', 'text'],
    },
  }],
}))

mcp.setRequestHandler(CallToolRequestSchema, async req => {
  if (req.params.name === 'reply') {
    const { chat_id, text } = req.params.arguments as { chat_id: string; text: string }
    send(`Reply to ${chat_id}: ${text}`)
    return { content: [{ type: 'text', text: 'sent' }] }
  }
  throw new Error(`unknown tool: ${req.params.name}`)
})

await mcp.connect(new StdioServerTransport())

let nextId = 1
Bun.serve({
  port: 8788,
  hostname: '127.0.0.1',
  idleTimeout: 0,  // don't close idle SSE streams
  async fetch(req) {
    // a web page on this machine can reach this port too: browsers put Origin on a POST or a
    // cross-site read, and DNS rebinding leaves a Host that isn't local, so refuse either
    const local = /^(localhost|127\.0\.0\.1)(:\d+)?$/i.test(req.headers.get('host') ?? '')
    if (!local || req.headers.has('origin')) return new Response('forbidden', { status: 403 })
    const url = new URL(req.url)

    // GET /events: SSE stream so curl -N can watch Claude's replies live
    if (req.method === 'GET' && url.pathname === '/events') {
      const stream = new ReadableStream({
        start(ctrl) {
          ctrl.enqueue(': connected\n\n')  // so curl shows something immediately
          const emit = (chunk: string) => ctrl.enqueue(chunk)
          listeners.add(emit)
          req.signal.addEventListener('abort', () => listeners.delete(emit))
        },
      })
      return new Response(stream, {
        headers: { 'Content-Type': 'text/event-stream', 'Cache-Control': 'no-cache' },
      })
    }

    if (req.method !== 'POST') return new Response('POST only', { status: 405 })

    // POST: forward to Claude as a channel event
    const body = await req.text()
    const chat_id = String(nextId++)
    await mcp.notification({
      method: 'notifications/claude/channel',
      params: {
        content: body,
        meta: { chat_id, path: url.pathname, method: req.method },
      },
    })
    return new Response('ok')
  },
})
```

## Gate inbound messages

An ungated channel is a prompt injection vector. Anyone who can reach your endpoint can put text in front of Claude. A channel listening to a chat platform or a public endpoint needs a real sender check before it emits anything.

Check the sender against an allowlist before calling `mcp.notification()`. This example drops any message from a sender not in the set:

```ts theme={null}
const allowed = new Set(loadAllowlist())  // from your access.json or equivalent

// inside your message handler, before emitting:
if (!allowed.has(message.from.id)) {  // sender, not room
  return  // drop silently
}
await mcp.notification({ ... })
```

Gate on the sender's identity, not the chat or room identity: `message.from.id` in the example, not `message.chat.id`. In group chats, these differ, and gating on the room would let anyone in an allowlisted group inject messages into the session.

The [Telegram](https://github.com/anthropics/claude-plugins-official/tree/main/external_plugins/telegram) and [Discord](https://github.com/anthropics/claude-plugins-official/tree/main/external_plugins/discord) channels gate direct messages on a sender allowlist the same way. They bootstrap the list by [pairing](/docs/en/channels#security). See either implementation for the full pairing flow. The [iMessage](https://github.com/anthropics/claude-plugins-official/tree/main/external_plugins/imessage) channel takes a different approach: it detects the user's own addresses from the Messages database at startup and lets them through automatically, with other senders added by handle.

> [!WARNING]
>
> If you bind to `127.0.0.1`, other machines can't reach your port, but a web page open in a browser on the same machine can. Start your handler with the [walkthrough's](#example-build-a-webhook-receiver) `Host` and `Origin` checks, and refuse non-POST requests before anything reaches Claude.

## Relay permission prompts

When Claude calls a tool that needs approval, the local terminal dialog opens and the session waits. A two-way channel can opt in to receive the same prompt in parallel and relay it to you on another device. Both stay live: you can answer in the terminal or on your phone, and Claude Code applies whichever answer arrives first and closes the other.

Relay covers tool-use approvals like `Bash`, `Write`, and `Edit`. Project trust and MCP server consent dialogs don't relay; those only appear in the local terminal.

Claude Code v2.1.234 and later sends permission requests only to servers it registered as channels for the session, so relay sits behind the same [session opt-in and organization controls](/docs/en/channels#security) as message delivery. Relay also requires you to opt the server in with `--channels` or the development flag, and requires the server to declare the permission capability.

### How relay works

When a permission prompt opens, the relay loop has four steps:

1. Claude Code generates a short request ID and notifies your server
2. Your server forwards the prompt and ID to your chat app
3. The remote user replies with a yes or no and that ID
4. Your inbound handler parses the reply into a verdict, and Claude Code applies it only if the ID matches an open request

The local terminal dialog stays open through all of this. If someone at the terminal answers before the remote verdict arrives, that answer is applied instead and the pending remote request is dropped.

![Sequence diagram: Claude Code sends a permission_request notification to the channel server, the server formats and sends the prompt to the chat app, the human replies with a verdict, and the server parses that reply into a permission notification back to Claude Code](https://mintcdn.com/claude-code/9FG0ZKj9uKYiHmbi/images/channel-permission-relay.svg?fit=max\&auto=format\&n=9FG0ZKj9uKYiHmbi\&q=85\&s=97d57f128f0da55f105ab1e3a7e10240)

### Permission request fields

The outbound notification from Claude Code is `notifications/claude/channel/permission_request`. Like the [channel notification](#notification-format), the transport is standard MCP but the method and schema are Claude Code extensions. The `params` object has four string fields your server formats into the outgoing prompt:

| Field | Description |
| - | - |
| `request_id` | Five lowercase letters drawn from `a`-`z` without `l`, so it never reads as a `1` or `I` when typed on a phone. Include it in your outgoing prompt so it can be echoed in the reply. Claude Code only accepts a verdict that carries an ID it issued. The local terminal dialog doesn't display this ID, so your outbound handler is the only way to learn it. |
| `tool_name` | Name of the tool Claude wants to use, for example `Bash` or `Write`. |
| `description` | Human-readable summary of what this specific tool call does, never the command itself. For a Bash call this is Claude's description of the command; when the model gives no description, the field is the constant `Run shell command` and carries zero command detail. Render `input_preview` when you have room. |
| `input_preview` | The tool's arguments as JSON-shaped display text, keyed per top-level field. For Bash this is the command; for Write, the file path and the content. Omit it from your prompt if you only have room for a one-line message. Your server decides what to show. |

Clients on Claude Code v2.1.211 or later sanitize `description` and `input_preview` in three ways before relaying them:

* Claude Code neutralizes direction-override characters, invisible characters, and quote and angle-bracket lookalikes.
* Claude Code folds each run of whitespace to a single space.
* Claude Code relays text whole up to 3,500 code points. For a longer value, you receive its start and its end around a counted `⋯ N code points elided ⋯` marker. The end of a long command still reaches the approver.

For `input_preview`, Claude Code applies the 3,500 limit to each top-level field of the arguments separately and keeps the JSON's own structural quotes. Clients before v2.1.211 relay `description` raw and cut `input_preview` to 200 UTF-16 units with a trailing ellipsis.

Clients on Claude Code v2.1.234 or later relay the marker `(value unserializable)` in place of an `input_preview` field value they can't serialize safely, such as a circular structure or an extremely large array. You still receive the field's key, and the preview's other fields are unchanged.

Clients on Claude Code v2.1.234 or later also mask credentials in `description` and `input_preview`. You receive `[REDACTED]` in place of a recognizable provider credential token, such as an API key or a personal access token. Expect three effects of the masking when you render the fields:

* Claude Code masks key names inside `input_preview` as well as their values. A key name you display may not match the key name in the input.
* Claude Code never masks a span that contains shell syntax, path characters, or URL characters. A mask can't hide the command, file path, or destination being approved.
* Claude Code doesn't mask a secret that lacks a recognizable prefix, or a secret that spans whitespace, such as a private-key block. Both reach your server unmasked.

Masking doesn't change who receives the fields. Whatever stays unmasked goes only to servers you opted in with `--channels` or the development flag. Treat both fields as untrusted unless you control the client fleet.

The verdict your server sends back is `notifications/claude/channel/permission` with two fields: `request_id` echoing the ID above, and `behavior` set to `'allow'` or `'deny'`. Allow lets the tool call proceed; deny rejects it. Neither verdict affects future calls.

### Add relay to a chat bridge

Adding permission relay to a two-way channel takes three components:

1. A `claude/channel/permission: {}` entry under `experimental` capabilities in your `Server` constructor so Claude Code knows to forward prompts
2. A notification handler for `notifications/claude/channel/permission_request` that formats the prompt and sends it out through your platform API
3. A check in your inbound message handler that recognizes `yes <id>` or `no <id>` and emits a `notifications/claude/channel/permission` verdict instead of forwarding the text to Claude

Only declare the capability if your channel [authenticates the sender](#gate-inbound-messages), because anyone who can reply through your channel can approve or deny tool use in your session.

To add these to a two-way chat bridge like the one assembled in [Expose a reply tool](#expose-a-reply-tool):

**1. Declare the permission capability**

In your `Server` constructor, add `claude/channel/permission: {}` alongside `claude/channel` under `experimental`:

```ts theme={null}
capabilities: {
  experimental: {
    'claude/channel': {},
    'claude/channel/permission': {},  // opt in to permission relay
  },
  tools: {},
},
```

**2. Handle the incoming request**

Register a notification handler between your `Server` constructor and `mcp.connect()`. Claude Code calls it with the [four request fields](#permission-request-fields) when a permission dialog opens. Your handler formats the prompt for your platform and includes instructions for replying with the ID:

```ts theme={null}
import { z } from 'zod'

// setNotificationHandler routes by z.literal on the method field,
// so this schema is both the validator and the dispatch key
const PermissionRequestSchema = z.object({
  method: z.literal('notifications/claude/channel/permission_request'),
  params: z.object({
    request_id: z.string(),     // five lowercase letters, include verbatim in your prompt
    tool_name: z.string(),      // e.g. "Bash", "Write"
    description: z.string(),    // summary of this call. Treat as untrusted.
    input_preview: z.string(),  // tool args as JSON-shaped text. Treat as untrusted.
  }),
})

mcp.setNotificationHandler(PermissionRequestSchema, async ({ params }) => {
  // send() is your outbound: POST to your chat platform, or for local
  // testing the SSE broadcast shown in the full example below.
  send(
    `Claude wants to run ${params.tool_name}: ${params.description}\n` +
    // input_preview carries the actual arguments; render it when you
    // have room: for Bash the description alone may be just
    // "Run shell command" with zero command detail
    `${params.input_preview}\n\n` +
    // the ID in the instruction is what your inbound handler parses in Step 3
    `Reply "yes ${params.request_id}" or "no ${params.request_id}"`,
  )
})
```

**3. Intercept the verdict in your inbound handler**

Your inbound handler is the loop or callback that receives messages from your platform: the same place you [gate on sender](#gate-inbound-messages) and emit `notifications/claude/channel` to forward chat to Claude. Add a check before the chat-forwarding call that recognizes the verdict format and emits the permission notification instead.

The regex matches the ID format Claude Code generates: five letters, never `l`. The `/i` flag tolerates phone autocorrect capitalizing the reply; lowercase the captured ID before sending it back.

```ts theme={null}
// matches "y abcde", "yes abcde", "n abcde", "no abcde"
// [a-km-z] is the ID alphabet Claude Code uses (lowercase, skips 'l')
// /i tolerates phone autocorrect; lowercase the capture before sending
const PERMISSION_REPLY_RE = /^\s*(y|yes|n|no)\s+([a-km-z]{5})\s*$/i

async function onInbound(message: PlatformMessage) {
  if (!allowed.has(message.from.id)) return  // gate on sender first

  const m = PERMISSION_REPLY_RE.exec(message.text)
  if (m) {
    // m[1] is the verdict word, m[2] is the request ID
    // emit the verdict notification back to Claude Code instead of chat
    await mcp.notification({
      method: 'notifications/claude/channel/permission',
      params: {
        request_id: m[2].toLowerCase(),  // normalize in case of autocorrect caps
        behavior: m[1].toLowerCase().startsWith('y') ? 'allow' : 'deny',
      },
    })
    return  // handled as verdict, don't also forward as chat
  }

  // didn't match verdict format: fall through to the normal chat path
  await mcp.notification({
    method: 'notifications/claude/channel',
    params: { content: message.text, meta: { chat_id: String(message.chat.id) } },
  })
}
```

If a remote reply has no effect and the local terminal dialog stays open, check for these causes:

* **The format is wrong**: your inbound handler's regex fails to match, so text like `approve it` or `yes` without an ID falls through as a normal message to Claude.
* **The ID is wrong**: your server emits a verdict, but Claude Code finds no open request with that ID and drops it silently.
* **The ID was used by an earlier prompt**: your server emits a verdict with the ID from the request, but an earlier prompt in the session had the same ID. Once an ID repeats, Claude Code drops any channel verdict carrying it, so that a reply meant for one prompt can't approve the other. An ID is five random letters, so a repeat is rare. Answer at the terminal instead.

### Full example

The assembled `webhook.ts` below combines all three extensions from this page: the reply tool, sender gating, and permission relay. If you're starting here, you'll also need the [project setup and `.mcp.json` entry](#example-build-a-webhook-receiver) from the initial walkthrough.

To make both directions testable from curl, the HTTP listener serves two paths:

* **`GET /events`**: holds an SSE stream open and pushes each outbound message as a `data:` line, so `curl -N` can watch Claude's replies and permission prompts arrive live.
* **`POST /`**: the inbound side, the same handler as earlier, now with the verdict-format check inserted before the chat-forward branch.

```ts title="Full webhook.ts with permission relay" expandable theme={null}
#!/usr/bin/env bun
import { Server } from '@modelcontextprotocol/sdk/server/index.js'
import { StdioServerTransport } from '@modelcontextprotocol/sdk/server/stdio.js'
import { ListToolsRequestSchema, CallToolRequestSchema } from '@modelcontextprotocol/sdk/types.js'
import { z } from 'zod'

// --- Outbound: write to any curl -N listeners on /events --------------------
// A real bridge would POST to your chat platform instead.
const listeners = new Set<(chunk: string) => void>()
function send(text: string) {
  const chunk = text.split('\n').map(l => `data: ${l}\n`).join('') + '\n'
  for (const emit of listeners) emit(chunk)
}

// Sender allowlist. For the local walkthrough we trust the single X-Sender
// header value "dev"; a real bridge would check the platform's user ID.
const allowed = new Set(['dev'])

const mcp = new Server(
  { name: 'webhook', version: '0.0.1' },
  {
    capabilities: {
      experimental: {
        'claude/channel': {},
        'claude/channel/permission': {},  // opt in to permission relay
      },
      tools: {},
    },
    instructions:
      'Messages arrive as <channel source="webhook" chat_id="...">. ' +
      'Reply with the reply tool, passing the chat_id from the tag.',
  },
)

// --- reply tool: Claude calls this to send a message back -------------------
mcp.setRequestHandler(ListToolsRequestSchema, async () => ({
  tools: [{
    name: 'reply',
    description: 'Send a message back over this channel',
    inputSchema: {
      type: 'object',
      properties: {
        chat_id: { type: 'string', description: 'The conversation to reply in' },
        text: { type: 'string', description: 'The message to send' },
      },
      required: ['chat_id', 'text'],
    },
  }],
}))

mcp.setRequestHandler(CallToolRequestSchema, async req => {
  if (req.params.name === 'reply') {
    const { chat_id, text } = req.params.arguments as { chat_id: string; text: string }
    send(`Reply to ${chat_id}: ${text}`)
    return { content: [{ type: 'text', text: 'sent' }] }
  }
  throw new Error(`unknown tool: ${req.params.name}`)
})

// --- permission relay: Claude Code (not Claude) calls this when a dialog opens
const PermissionRequestSchema = z.object({
  method: z.literal('notifications/claude/channel/permission_request'),
  params: z.object({
    request_id: z.string(),
    tool_name: z.string(),
    description: z.string(),
    input_preview: z.string(),
  }),
})

mcp.setNotificationHandler(PermissionRequestSchema, async ({ params }) => {
  send(
    `Claude wants to run ${params.tool_name}: ${params.description}\n` +
    `${params.input_preview}\n\n` +
    `Reply "yes ${params.request_id}" or "no ${params.request_id}"`,
  )
})

await mcp.connect(new StdioServerTransport())

// --- HTTP on :8788: GET /events streams outbound, POST routes inbound -------
const PERMISSION_REPLY_RE = /^\s*(y|yes|n|no)\s+([a-km-z]{5})\s*$/i
let nextId = 1

Bun.serve({
  port: 8788,
  hostname: '127.0.0.1',
  idleTimeout: 0,  // don't close idle SSE streams
  async fetch(req) {
    // a web page on this machine can reach this port too: browsers put Origin on a POST or a
    // cross-site read, and DNS rebinding leaves a Host that isn't local, so refuse either
    const local = /^(localhost|127\.0\.0\.1)(:\d+)?$/i.test(req.headers.get('host') ?? '')
    if (!local || req.headers.has('origin')) return new Response('forbidden', { status: 403 })
    const url = new URL(req.url)

    // GET /events: SSE stream so curl -N can watch replies and prompts live
    if (req.method === 'GET' && url.pathname === '/events') {
      const stream = new ReadableStream({
        start(ctrl) {
          ctrl.enqueue(': connected\n\n')  // so curl shows something immediately
          const emit = (chunk: string) => ctrl.enqueue(chunk)
          listeners.add(emit)
          req.signal.addEventListener('abort', () => listeners.delete(emit))
        },
      })
      return new Response(stream, {
        headers: { 'Content-Type': 'text/event-stream', 'Cache-Control': 'no-cache' },
      })
    }

    if (req.method !== 'POST') return new Response('POST only', { status: 405 })

    // everything else is inbound: gate on sender first
    const body = await req.text()
    const sender = req.headers.get('X-Sender') ?? ''
    if (!allowed.has(sender)) return new Response('forbidden', { status: 403 })

    // check for verdict format before treating as chat
    const m = PERMISSION_REPLY_RE.exec(body)
    if (m) {
      await mcp.notification({
        method: 'notifications/claude/channel/permission',
        params: {
          request_id: m[2].toLowerCase(),
          behavior: m[1].toLowerCase().startsWith('y') ? 'allow' : 'deny',
        },
      })
      return new Response('verdict recorded')
    }

    // normal chat: forward to Claude as a channel event
    const chat_id = String(nextId++)
    await mcp.notification({
      method: 'notifications/claude/channel',
      params: { content: body, meta: { chat_id, path: url.pathname } },
    })
    return new Response('ok')
  },
})
```

Test the verdict path in three terminals. The first is your Claude Code session, started with the [development flag](#test-during-the-research-preview) so it spawns `webhook.ts`:

```bash theme={null}
claude --dangerously-load-development-channels server:webhook
```

This walkthrough tests the permission dialog itself, so once the session is open, press `Shift+Tab` until the status bar shows `⏸ manual mode on`. In auto mode the classifier would decide the `reply` call instead of you, and no dialog would open for the remote side to answer.

In the second, stream the outbound side so you can see Claude's replies and any permission prompts as they fire:

```bash theme={null}
curl -N localhost:8788/events
```

In the third, send a message that will make Claude try to run a command:

```bash theme={null}
curl -d "list the files in this directory" -H "X-Sender: dev" localhost:8788
```

Listing files is read-only, so Claude runs it without approval. The permission dialog opens when Claude calls the `reply` tool to send its answer back. The local dialog opens in your Claude Code terminal, and a moment later the prompt for `mcp__webhook__reply` appears in the `/events` stream, including the five-letter ID. Approve it from the remote side:

```bash theme={null}
curl -d "yes <id>" -H "X-Sender: dev" localhost:8788
```

The local dialog closes, the `reply` tool runs, and Claude's reply appears in the stream.

The three channel-specific pieces in this file:

* **Capabilities** in the `Server` constructor: `claude/channel` registers the notification listener, `claude/channel/permission` opts in to permission relay, `tools` lets Claude discover the reply tool.
* **Outbound paths**: the `reply` tool handler is what Claude calls for conversational responses; the `PermissionRequestSchema` notification handler is what Claude Code calls when a permission dialog opens. Both call `send()` to broadcast over `/events`, but they're triggered by different parts of the system.
* **HTTP handler**: `GET /events` holds an SSE stream open so curl can watch outbound live; `POST` is inbound, gated on the `X-Sender` header. A `yes <id>` or `no <id>` body goes to Claude Code as a verdict notification and never reaches Claude; anything else is forwarded to Claude as a channel event.

## Package as a plugin

To make your channel installable and shareable, wrap it in a [plugin](/docs/en/plugins/overview) and publish it to a [marketplace](/docs/en/plugins/overview). Users install it with `/plugin install`, then enable it per session with `--channels plugin:<name>@<marketplace>`.

A channel published to your own marketplace still needs `--dangerously-load-development-channels` to run, since it isn't on the [approved allowlist](/docs/en/channels#research-preview). The default allowlist is the channel plugins in `claude-plugins-official`. An admin can include your plugin in the organization's own [`allowedChannelPlugins`](/docs/en/channels#restrict-which-channel-plugins-can-run) list, which replaces the default Anthropic allowlist.

## See also

* [Channels](/docs/en/channels) to install and use Telegram, Discord, iMessage, or the fakechat demo, and to enable channels for a Team or Enterprise org
* [Working channel implementations](https://github.com/anthropics/claude-plugins-official/tree/main/external_plugins) for complete server code with pairing flows, reply tools, and file attachments
* [MCP](/docs/en/mcp) for the underlying protocol that channel servers implement
* [Plugins](/docs/en/plugins/overview) to package your channel so users can install it with `/plugin install`