# Checkpointing
Source: https://code.claude.com/docs/en/checkpointing

Track, rewind, and summarize Claude's edits and conversation to manage session state.

Claude Code automatically tracks Claude's file edits as you work. To undo edits, run `/rewind` or its alias `/undo` in your session to open the [rewind menu](#rewind-and-summarize).

## How checkpoints work

A checkpoint is a restore point for the files Claude edits.

### Automatic tracking

Claude Code tracks changes made by its file editing tools:

* Every prompt you send that starts a turn creates a new checkpoint
* Claude Code keeps file snapshots for the 100 most recent checkpoints in a session
* Claude Code saves checkpoints with the conversation, so you can still run `/rewind` after you resume a session
* Claude Code deletes a session's file snapshots in the [retention sweep](/docs/en/claude-directory#cleaned-up-automatically), by default about 30 days after the session last saved one. Rewinding to a checkpoint whose snapshots are gone can fail with [`No files were restored`](/docs/en/errors#no-files-were-restored). To keep snapshots longer, set [`cleanupPeriodDays`](/docs/en/settings-reference#cleanupperioddays).

### Rewind and summarize

Run `/rewind`, or press `Esc` twice when the prompt input is empty, to open the rewind menu.

> [!NOTE]
>
> In [vim mode](/docs/en/interactive-mode#vim-editor-mode), press `Esc` twice from NORMAL mode. Outside vim mode, if the prompt input contains text, double `Esc` clears it instead of opening the menu. The cleared text is saved to your input history, so press `Up` to recall it after you finish in the rewind menu.

The rewind menu lists the prompts you sent during the session. Select the point you want to act on, then choose an action:

* **Restore code and conversation**: revert both code and conversation to that point
* **Restore conversation**: rewind to that message while keeping current code
* **Restore code**: revert file changes while keeping the conversation
* **Summarize from here**: compress the conversation from this point forward into a summary, freeing context window space
* **Summarize up to here**: compress the conversation before this point into a summary, keeping later messages intact
* **Never mind**: return to the message list without making changes

The two code restore options appear only when the selected checkpoint has tracked file changes to revert.

After restoring the conversation or choosing Summarize from here, the original prompt from the selected message is restored into the input field so you can re-send or edit it.

Choosing Summarize up to here leaves you at the end of the conversation with the input empty. With either summarize option, a **Summarized conversation** marker appears in the conversation where the compressed messages were.

#### Delete rewound messages

The messages you rewound past stay in the session's [transcript](/docs/en/sessions#where-transcripts-are-stored) until the [retention sweep](/docs/en/claude-directory#cleaned-up-automatically) deletes it, and your prompts stay in your [prompt history](/docs/en/claude-directory#kept-until-you-delete-them).

To delete a project's transcripts, prompt history, and related state, run [`claude purge`](/docs/en/claude-directory#clear-local-data) in your shell. Images and [large text](/docs/en/terminal-config#paste-large-content) you pasted remain after you purge, until the retention sweep deletes them by age. To delete them sooner, delete `~/.claude/paste-cache/` and each session's `images/` folder under [Claude Code's temp directory](/docs/en/claude-directory#session-scratchpad-directory).

#### Rewound messages can return if you exit before your next prompt

To remove rewound messages that came back, run `/rewind` in the session, select the prompt you rewound to, then select the **Restore conversation** option. Before you exit, send Claude a prompt. Files you restored stay as the rewind left them.

#### Rewind past a cleared conversation

If you ran `/clear` earlier in the same Claude Code process, the rewind menu shows an additional entry at the top of the list labeled `/resume <session-id> (previous session)`. Select it to resume the conversation that was active before `/clear` ran. The entry is available until you exit Claude Code or resume a different session.

#### Guide a summary

Summarizing doesn't change files on disk, and the original messages stay in the session transcript, so Claude can still reference the details. To guide what the summary focuses on, highlight a **Summarize** option with the arrow keys and type instructions where the row reads **add context (optional)**, then press `Enter`. Selecting the option with its number key summarizes immediately without instructions.

> [!NOTE]
>
> Summarize keeps you in the same session and compresses context, like a targeted `/compact`. To branch off and try a different approach while preserving the original session intact, use [`/branch`](/docs/en/sessions#branch-a-session) or `claude --continue --fork-session` instead.

### Rewind in VS Code

In the [VS Code extension](/docs/en/vs-code), you can rewind from the chat panel. Hover over a message, click its rewind button, then choose an option:

* **Rewind code to here**: revert file changes to before this message, within the [limitations](#limitations), and keep the whole conversation.
* **Fork session from here**: start a new branch of the conversation at this message and keep the file changes.
* **Fork session and rewind code**: start a new branch of the conversation and revert file changes to before this message.
* **Rewind session to here**: replace this session with a copy that ends before this message while keeping code changes intact. To read the later messages, open the original under [**Archived sessions**](/docs/en/vs-code-guide#archive-or-restore-a-session). Requires Claude Code v2.1.339 or later with the [**New Look** setting](/docs/en/vs-code-settings#turn-the-new-look-on-or-off) on.

## Common use cases

Checkpoints are particularly useful when:

* **Exploring alternatives**: try different implementation approaches without losing your starting point
* **Recovering from mistakes**: quickly undo changes that introduced bugs or broke functionality
* **Iterating on features**: experiment with variations knowing you can revert to working states
* **Freeing context space**: summarize a verbose debugging session from the midpoint forward, keeping your initial instructions intact

## Limitations

### Bash command changes not tracked

Once Claude has edited a file with its file editing tools in your conversation, `/rewind` undoes changes that Bash commands make to that file afterward. A file that only Bash commands changed isn't tracked and stays as it is. To revert it, use version control, such as Git.

Under each prompt, the rewind menu counts changes to files Claude had already edited, whatever made them. A prompt where a shell command changed such a file lists file changes too.

### Subagent edits not restored

A [subagent](/docs/en/sub-agents) makes edits with Claude's file editing tools, but Claude Code usually doesn't capture those edits in your session's checkpoints. Whether rewinding restores them depends on how the subagent runs:

* **Foreground forked skill**: a [skill with `context: fork`](/docs/en/skills#run-skills-in-a-subagent) that runs in the foreground edits your working tree during your own turn, so rewinding restores its edits as usual. Set `background: false` to run a fork in the foreground; a few situations, [listed on the skills page](/docs/en/skills#run-skills-in-a-subagent), run it there regardless of the setting.
* **Any other subagent**: rewinding restores only the files Claude had already edited in your conversation. The subagent's edits to other files stay, so use version control, such as Git, to revert them. This includes a forked skill that runs in the background, the default, and a background [`/code-review --fix`](/docs/en/code-review-local) run.

### External changes can be lost

If Claude used its file editing tools on a file in your conversation, restoring code can discard changes you or another session made to that file after the selected checkpoint. Commit or copy the file yourself before you restore. Files that Claude's file editing tools didn't touch stay as they are.

### Messages sent mid-turn not checkpointed

In the rewind menu, a message you [typed while Claude was still working](/docs/en/interactive-mode#queue-messages-while-claude-works) can be marked **No code restore**. The marked message has no [checkpoint](#how-checkpoints-work) of its own.

To undo the file edits Claude made after that message, select the prompt that started the turn and choose **Restore code** or **Restore code and conversation**. That reverts Claude's file edits from the whole turn, including the ones from before your message arrived.

### Symlinked and hard-linked paths not restored

When you pick **Restore code** or **Restore code and conversation** from the `/rewind` menu, Claude Code skips any tracked path that is a symlink or hard link and shows a `Restored the code, but skipped N files` warning. The skipped files keep their current contents. To undo the session's changes to one of them, ask Claude to reverse the edit or edit the file yourself.

For other skip reasons and how to list the skipped files, see [the skipped-files entry in the error reference](/docs/en/errors#restored-the-code-but-skipped-files).

### Not a replacement for version control

Checkpoints are designed for quick, session-level recovery. For permanent version history and collaboration, continue using version control, such as Git, for commits, branches, and long-term history.

## See also

* [Interactive mode](/docs/en/interactive-mode) - Keyboard shortcuts and session controls
* [Commands](/docs/en/commands) - Accessing checkpoints using `/rewind`
* [CLI reference](/docs/en/cli-reference) - Command-line options