# CLI reference
Source: https://code.claude.com/docs/en/cli-reference

Reference for the Claude Code command-line interface, including commands and flags.

## CLI commands

You can start sessions, pipe content, resume conversations, and manage updates with these commands:

| Command | Description | Example |
| :- | :- | :- |
| `claude` | Start interactive session | `claude` |
| `claude "query"` | Start interactive session with initial prompt | `claude "explain this project"` |
| `claude -p "query"` | Query via SDK, then exit | `claude -p "explain this function"` |
| `cat file \| claude -p "query"` | Process piped content | `cat logs.txt \| claude -p "explain"` |
| `claude -c` | Continue most recent conversation in current directory | `claude -c` |
| `claude -c -p "query"` | Continue via SDK | `claude -c -p "Check for type errors"` |
| `claude -r "<session>" "query"` | Resume session by ID or name | `claude -r "auth-refactor" "Finish this PR"` |
| `claude update` | Update to latest version | `claude update` |
| `claude gateway` | Start the self-hosted [Claude apps gateway](/docs/en/claude-apps-gateway) server, for administrators deploying SSO and policy in front of Claude Code. Requires `--config` pointing at a [`gateway.yaml`](/docs/en/claude-apps-gateway-config). | `claude gateway --config gateway.yaml` |
| `claude install [version]` | Install or reinstall the native binary. Accepts a version like `2.1.118`, or `stable` or `latest`. See [Install a specific version](/docs/en/setup#install-a-specific-version) | `claude install stable` |
| `claude auth login` | Sign in to your Anthropic account. Use `--email` to pre-fill your email address, `--sso` to force SSO authentication, and `--console` to sign in with Anthropic Console for API usage billing instead of a Claude subscription. If managed settings require a [Claude apps gateway](/docs/en/claude-apps-gateway) sign-in, run the command with no flags in a terminal, on v2.1.316 or later. If the command points you to `/login`, run that inside `claude` | `claude auth login --console` |
| `claude auth logout` | Log out from your Anthropic account | `claude auth logout` |
| `claude auth status` | Show authentication status as JSON. Use `--text` for human-readable output. Exits with code 0 if logged in, 1 if not. The JSON includes a `configDirectory` field naming the [configuration directory](/docs/en/claude-directory) the CLI uses. The field requires Claude Code v2.1.268 or later. The JSON's `authMethod` field is one of `none`, `claude.ai`, `oauth_token`, `api_key`, `api_key_helper`, or `third_party`. From v2.1.318, its `loginExpiresAt` field gives [a stored login's latest expected end date](/docs/en/authentication#check-when-a-stored-login-ends), or `null` | `claude auth status` |
| `claude agents` | Open [agent view](/docs/en/agent-view) to monitor and dispatch parallel background sessions. Use `--cwd <path>` to show only sessions started under that directory, or `--json` to print active sessions as a JSON array for scripting (`--json --all` also includes completed background sessions). Pass `--permission-mode`, `--model`, `--effort`, or `--agent` to set [defaults for dispatched sessions](/docs/en/agent-view#permission-mode-model-and-effort). Accepts `--settings`, `--add-dir`, `--plugin-dir`, and `--mcp-config` like the top-level `claude` command. Opening agent view requires an interactive terminal | `claude agents --json` |
| `claude attach <id\|name>` | Attach to a [background session](/docs/en/agent-view#manage-sessions-from-the-shell) in this terminal. Passing part of a running session's name in place of the ID requires Claude Code v2.1.290 or later | `claude attach 7c5dcf5d` |
| `claude auto-mode defaults` | Print the [auto mode](/docs/en/permission-modes#eliminate-prompts-with-auto-mode) classifier rules built into Claude Code as JSON. Use `claude auto-mode config` to see those rules with your settings applied. `--label <prefix>` prints only the rules whose label starts with that prefix, matched case-insensitively. Requires Claude Code v2.1.208 or later | `claude auto-mode defaults --label 'Git Destructive'` |
| `claude auto-mode reset` | Restore the default [auto mode](/docs/en/permission-modes#eliminate-prompts-with-auto-mode) configuration by removing the `autoMode` section from your user settings file. Prompts for confirmation before writing; pass `-y`/`--yes` to skip the prompt. Rules from [managed settings](/docs/en/server-managed-settings) or the `--settings` flag still apply. Requires Claude Code v2.1.212 or later. See [Inspect the defaults and your effective config](/docs/en/auto-mode-config#inspect-the-defaults-and-your-effective-config) | `claude auto-mode reset --yes` |
| `claude daemon logs` | Follow the background-session [supervisor's](/docs/en/agent-view#the-supervisor-process) log file, `~/.claude/daemon.log`, printing new lines as they arrive until you press `Ctrl+C` | `claude daemon logs` |
| `claude daemon run` | Run the background-session [supervisor](/docs/en/agent-view#the-supervisor-process) in the foreground of this terminal, printing its log | `claude daemon run` |
| `claude daemon status` | Print the background-session [supervisor's](/docs/en/agent-view#the-supervisor-process) state, version, socket directory, and worker count for diagnostics. Exits 1 if the supervisor isn't running | `claude daemon status` |
| `claude daemon stop --any` | Stop the background-session [supervisor](/docs/en/agent-view#the-supervisor-process) and the sessions it hosts. Pass `--keep-workers` to leave background sessions running for the next supervisor to reconnect to. `--any` confirms stopping an on-demand supervisor, which is the default. Use this to recover from an [unresponsive supervisor](/docs/en/agent-view#agent-view-says-the-background-service-did-not-respond) | `claude daemon stop --any --keep-workers` |
| `claude doctor` | Print read-only installation and settings diagnostics from the terminal without starting a session, including install health, settings-file validation errors, and Remote Control eligibility. For the in-session setup checkup that can also apply fixes, run [`/doctor`](/docs/en/commands#all-commands) | `claude doctor` |
| `claude import [source]` | Start an interactive session that runs [`/import`](/docs/en/commands#all-commands) to bring configuration from other coding agents into Claude Code. Accepts the same `--dry-run` and `--yes` options as the command. Not available on Amazon Bedrock, Google Cloud's Agent Platform, Microsoft Foundry, or Claude Platform on AWS. Also unavailable when you turn off [feature-flag fetching](/docs/en/env-vars#features-that-need-feature-flag-fetching). Requires Claude Code v2.1.213 or later | `claude import codex --dry-run` |
| `claude logs <id\|name>` | Print recent output from a [background session](/docs/en/agent-view#manage-sessions-from-the-shell). Passing part of a session's name in place of the ID requires Claude Code v2.1.290 or later | `claude logs 7c5dcf5d` |
| `claude mcp` | Configure Model Context Protocol (MCP) servers | See the [Claude Code MCP documentation](/docs/en/mcp). |
| `claude mcp add --web <name> <url>` | Add a remote MCP server to your claude.ai account as a connector. Sends you to claude.ai to finish adding it. Requires Claude Code v2.1.330 or later, and v2.1.332 or later on Team and Enterprise plans. For the plans and steps, see [Add a connector from your terminal](/docs/en/mcp#add-a-connector-from-your-terminal) | `claude mcp add --web notion https://mcp.notion.com/mcp` |
| `claude mcp login <name>` | Run a configured MCP server's OAuth flow without opening the interactive `/mcp` panel. Works for HTTP, SSE, and claude.ai connector servers. Add `--no-browser` over SSH to print the authorization URL instead of opening a browser. For an HTTP or SSE server, paste the redirect URL back at the prompt. For a claude.ai connector, see [Authorize a connector again from your shell](/docs/en/remote-control#authorize-a-connector-again-from-your-shell). See [Authenticate from the command line](/docs/en/mcp#authenticate-from-the-command-line) | `claude mcp login sentry` |
| `claude mcp logout <name>` | Clear stored OAuth credentials for an MCP server | `claude mcp logout sentry` |
| `claude plugin` | Manage Claude Code [plugins](/docs/en/plugins/overview). Alias: `claude plugins`. See [plugin reference](/docs/en/plugins/cli-reference#claude-plugin-commands) for subcommands | `claude plugin install code-review@claude-plugins-official` |
| `claude purge [path]` | Delete local Claude Code state for a project, such as transcripts, task lists, debug logs, file-edit history, prompt history lines, and the project's entry in `~/.claude.json`. Omit `[path]` to pick from an interactive list. Flags: `--dry-run` to preview, `-y`/`--yes` to skip confirmation, `-i`/`--interactive` to confirm each item, `--all` for every project. See [Clear local data](/docs/en/claude-directory#clear-local-data) | `claude purge ~/work/repo --dry-run` |
| `claude remote-control` | Start a [Remote Control](/docs/en/remote-control) server to control Claude Code from claude.ai or the Claude app. Alias: `claude rc`. Runs in server mode (no local interactive session). See [Server mode flags](/docs/en/remote-control#start-a-remote-control-session). After you stop the server, you can bring back the sessions it was serving. See [Resume sessions after stopping the server](/docs/en/remote-control#resume-sessions-after-stopping-the-server) | `claude remote-control --name "My Project"` |
| `claude respawn <id>` | Restart a [background session](/docs/en/agent-view#manage-sessions-from-the-shell), running or stopped. Use `--all` to restart running sessions, for example to pick up an updated Claude Code binary | `claude respawn 7c5dcf5d` |
| `claude rm <id>` | Remove a [background session](/docs/en/agent-view#manage-sessions-from-the-shell) from the list. If Claude Code refuses to delete the session because of its worktree, see [Delete a session after Claude Code refuses](/docs/en/agent-view#delete-a-session-after-claude-code-refuses). The conversation transcript stays on your local machine, available through `claude --resume` | `claude rm 7c5dcf5d` |
| `claude self-hosted-agent-proxy` | Run a [self-hosted Agent Proxy](/docs/en/self-hosted-agent-proxy), which adds saved credentials to requests from sessions in your [self-hosted environment](/docs/en/self-hosted-environments). Use `run` to start it, `download` to fetch the pinned proxy version, `status` to show whether it's ready, and `doctor` to [check its health](/docs/en/self-hosted-agent-proxy-troubleshooting#health-checks-for-the-agent-proxy). Linux only, in public beta. Use Claude Code v2.1.352 or later. See [Set up the self-hosted Agent Proxy](/docs/en/self-hosted-agent-proxy-setup) | `claude self-hosted-agent-proxy status` |
| `claude self-hosted-runner` | Start a runner process that registers this machine or container with a [self-hosted environment](/docs/en/self-hosted-environments) and hosts Claude Code cloud sessions on your infrastructure. Run `claude self-hosted-runner setup` for a guided operator walkthrough, `claude self-hosted-runner doctor` to [diagnose a deployed runner](/docs/en/self-hosted-environments-deploy#troubleshooting), and `claude self-hosted-runner orchestrator` to spawn [on-demand runners](/docs/en/self-hosted-environments-configuration#on-demand-runners). Requires Claude Code v2.1.224 or later | `claude self-hosted-runner setup` |
| `claude setup-token` | Generate a long-lived OAuth token for CI and scripts. Prints the token to the terminal without saving it. See [Generate a long-lived token](/docs/en/authentication#generate-a-long-lived-token) | `claude setup-token` |
| `claude stop <id>` | Stop a [background session](/docs/en/agent-view#manage-sessions-from-the-shell). Also accepts `claude kill` | `claude stop 7c5dcf5d` |
| `claude ultrareview [target]` | Run [ultrareview](/docs/en/ultrareview#run-ultrareview-non-interactively) non-interactively. Prints findings to stdout and exits 0 on success or 1 on failure. Use `--json` for the raw payload and `--timeout <minutes>` to override the 45-minute default. Use `--post` on a `github.com` pull request target to post the finished findings to the PR as one plain comment from your GitHub account. `--no-post` is the default. `--post` and `--no-post` require Claude Code v2.1.227 or later. See [Post findings to the pull request](/docs/en/ultrareview#post-findings-to-the-pull-request) | `claude ultrareview 1234 --json` |

If you mistype a subcommand, Claude Code suggests the closest match and exits without starting a session. For example, `claude udpate` prints `Did you mean claude update?`.

`claude --dangerously-skip-permissions daemon <subcommand>` runs the `daemon` subcommand, so the subcommand works when `claude` is aliased to include the flag. Only a leading `--dangerously-skip-permissions` or `--allow-dangerously-skip-permissions` routes to `daemon` this way; with any other flag ahead of `daemon`, the subcommand doesn't run.

## CLI flags

Customize Claude Code's behavior with these command-line flags. `claude --help` doesn't list every flag.

| Flag | Description | Example |
| :- | :- | :- |
| `--add-dir` | Add additional working directories for Claude to read and edit files. Grants file access; Claude Code [doesn't discover](/docs/en/permissions#additional-directories-grant-file-access-not-configuration) most `.claude/` configuration from these directories. Validates that each path exists as a directory. You can't add most [network paths](/docs/en/errors#working-directory-is-a-network-path), such as `\\server\share`. To persist these directories across sessions, set [`permissions.additionalDirectories`](/docs/en/settings-reference#permissions-additionaldirectories) in settings | `claude --add-dir ../apps ../lib` |
| `--advisor <model>` | The advisor is deprecated and turns off starting in January 2027. Enable the server-side [advisor tool](/docs/en/advisor) for this session with a model alias, `fable`, `opus`, or `sonnet`, or a full model ID. Takes precedence over the `advisorModel` setting for the session. `fable` requires [Fable access](/docs/en/advisor#choose-an-advisor-model) | `claude --advisor opus` |
| `--agent` | Specify an agent for the current session (overrides the `agent` setting) | `claude --agent my-custom-agent` |
| `--agents` | Define custom subagents dynamically via JSON. Accepts the [fields listed for CLI-defined subagents](/docs/en/sub-agents#choose-the-subagent-scope). With `--print`, the value can instead be the path to a JSON file holding the object; the file form requires Claude Code v2.1.281 or later. If Claude Code exits at startup on an invalid value, see [`Invalid --agents configuration`](/docs/en/errors#invalid-agents-configuration) | `claude --agents '{"reviewer":{"description":"Reviews code","prompt":"You are a code reviewer"}}'` |
| `--allow-account-switch` | If `claude -p` with `--resume` or `--continue` stops with a `This session was started with` message, add this flag to continue on your current sign-in. Requires Claude Code v2.1.341 or later | `claude -p --continue --allow-account-switch "query"` |
| `--allow-dangerously-skip-permissions` | Add `bypassPermissions` to the `Shift+Tab` mode cycle without starting in it. While `bypassPermissions` is in the cycle of an interactive terminal session, most edits and commands Claude attempts in plan mode can run with no prompt, before you approve a plan. See [permission modes](/docs/en/permission-modes#skip-all-checks-with-bypasspermissions-mode) | `claude --permission-mode default --allow-dangerously-skip-permissions` |
| `--allowedTools`, `--allowed-tools` | Tools that execute without prompting for permission, with exceptions such as reads from [network paths](/docs/en/permissions#network-paths). See [permission rule syntax](/docs/en/settings-reference#permission-rule-syntax) for pattern matching. To restrict which tools are available, use `--tools` instead. If you name one of the [task-tracking tools](/docs/en/tools-reference#task-tool-availability) here, Claude Code also opts the session in | `"Bash(npm test)" "Read"` |
| `--append-subagent-system-prompt` | Append custom text to the end of every [subagent](/docs/en/sub-agents)'s system prompt, nested subagents included, apart from a [forked subagent](/docs/en/sub-agents#fork-the-current-conversation), which reuses the conversation's own prompt. Only applies in non-interactive mode with `-p`. Requires Claude Code v2.1.205 or later | `claude -p --append-subagent-system-prompt "Cite file paths in every answer" "query"` |
| `--append-subagent-system-prompt-file` | Load text from a file and append it to [subagent](/docs/en/sub-agents) system prompts. An alternative to `--append-subagent-system-prompt` for text too long to pass on the command line. The two flags can't be combined. Only applies in non-interactive mode with `-p` | `claude -p --append-subagent-system-prompt-file ./subagent-rules.txt "query"` |
| `--append-system-prompt` | Append custom text to the end of the default system prompt | `claude --append-system-prompt "Always use TypeScript"` |
| `--append-system-prompt-file` | Load additional system prompt text from a file and append to the default prompt | `claude --append-system-prompt-file ./extra-rules.txt` |
| `--autocompact <auto\|tokens>` | Set the [auto-compact window](/docs/en/model-config#set-the-auto-compact-window) for this session without changing your saved settings. Accepts the same values as `/autocompact`; that section covers the value forms and what overrides the flag. Requires Claude Code v2.1.221 or later | `claude --autocompact 500k` |
| `--ax-screen-reader` | Render screen-reader friendly output: flat text without decorative borders or animations. Forces the classic renderer, so the [`tui`](/docs/en/settings-reference#tui) setting has no effect; attached [background sessions](/docs/en/agent-view) still render fullscreen. Takes precedence over [`CLAUDE_AX_SCREEN_READER`](/docs/en/env-vars) and the [`axScreenReader`](/docs/en/settings-reference#axscreenreader) setting. Requires Claude Code v2.1.181 or later | `claude --ax-screen-reader` |
| `--bare` | Minimal mode: skip auto-discovery of your hooks and of skills, custom commands, subagents, MCP servers, auto memory, and CLAUDE.md so scripted calls start faster. Skills in a directory you pass with `--add-dir` still load. Claude has access to Bash, file read, and file edit tools. Sets [`CLAUDE_CODE_SIMPLE`](/docs/en/env-vars). See [bare mode](/docs/en/headless#start-faster-with-bare-mode) | `claude --bare -p "query"` |
| `--betas` | Beta headers to include in API requests with the `-p` flag, for API key users only | `claude -p "query" --betas context-1m-2025-08-07` |
| `--bg`, `--background` | Start the session as a [background agent](/docs/en/agent-view) and return immediately. Prints the session ID and management commands. Combine with `--exec` to run a shell command as a background job instead of a Claude session, or with `--agent` to run a specific subagent. Checks [workspace trust](/docs/en/permissions#project-allow-rules-and-workspace-trust) for the directory before it starts. Can't be combined with `-p`/`--print`; see the [error reference](/docs/en/errors#command-line-errors) | `claude --bg "investigate the flaky test"` |
| `--channels` | (Research preview) MCP servers whose [channel](/docs/en/channels) notifications Claude should listen for in this session. Space-separated list of `plugin:<name>@<marketplace>` entries. Requires Anthropic authentication through claude.ai or a Console API key | `claude --channels plugin:my-notifier@my-marketplace` |
| `--chrome` | Enable [Chrome browser integration](/docs/en/chrome) for web automation and testing | `claude --chrome` |
| `--cloud` | With a task description, create a new [cloud session](/docs/en/claude-code-on-the-web). With a session ID (`session_...` or `cse_...`) or a claude.ai/code URL, queue a message into that existing session instead, with `-p`. See [send a follow-up message](/docs/en/claude-code-on-the-web#send-follow-ups-from-the-cli). | `claude --cloud "Fix the login bug"` |
| `--continue`, `-c` | Load the most recent conversation in the current directory, including [finished background sessions](/docs/en/sessions#where-the-session-picker-looks) and sessions that added this directory with `/add-dir`. Skips sessions created with `claude -p` or the Agent SDK, and sessions whose first prompt was `/loop`. To include them, run `claude -p --continue "query"` | `claude --continue` |
| `--correlation-id <id>` | With `--environment`, pass an ID to the [`spawn-runner` hook](/docs/en/self-hosted-environments-configuration#the-spawn-runner-hook) as `CLAUDE_RUNNER_CORRELATION_ID`. Requires Claude Code v2.1.328 or later | `claude -p "Run the build" --environment ccpool_abc123 --correlation-id build-4821` |
| `--dangerously-load-development-channels` | Enable [channels](/docs/en/channels-reference#test-during-the-research-preview) that are not on the approved allowlist, for local development. Accepts `plugin:<name>@<marketplace>` and `server:<name>` entries. Prompts for confirmation, so it takes effect in interactive sessions. With `-p`, Claude Code ignores the flag | `claude --dangerously-load-development-channels server:webhook` |
| `--dangerously-skip-permissions` | Skip permission prompts. Equivalent to `--permission-mode bypassPermissions`. See [permission modes](/docs/en/permission-modes#skip-all-checks-with-bypasspermissions-mode) for what this skips and what still applies. For sessions started with `--bg`, the mode [persists when the supervisor restarts the session](/docs/en/agent-view#permission-mode-model-and-effort) | `claude --dangerously-skip-permissions` |
| `--debug` | Enable debug mode with optional category filtering, such as `--debug='mcp,startup'` or `--debug='!mcp'`. The filter binds only in the `=` form; a space-separated filter enables debug mode without filtering | `claude --debug='mcp,startup'` |
| `--debug-file <path>` | Write debug logs to a specific file path. Implicitly enables debug mode. Takes precedence over `CLAUDE_CODE_DEBUG_LOGS_DIR` | `claude --debug-file /tmp/claude-debug.log` |
| `--desktop` | Open the [Claude Desktop app](/docs/en/desktop) on the current directory and exit without starting a session in the terminal. With a Claude subscription, add `--continue`, or `--resume` with a session ID, to [open that session in Desktop](/docs/en/desktop#coming-from-the-cli). Takes no prompt and no other flags except `--verbose` and the `--debug` flags. Requires Claude Code v2.1.285 or later. See the [`/desktop` requirements](/docs/en/desktop#coming-from-the-cli) for supported platforms, sign-ins, and their minimum versions | `claude --desktop` |
| `--disable-slash-commands` | Disable all skills and commands for this session | `claude --disable-slash-commands` |
| `--disallowedTools`, `--disallowed-tools` | Deny rules for a session that runs on the machine where you start it. A bare tool name removes the matching tools from Claude's context: `"Edit"` removes Edit, `"*"` removes every tool, and `"mcp__*"` removes every MCP tool. A scoped rule such as `Bash(rm *)` leaves the tool available and denies only calls that match [as written](/docs/en/permissions#bash-rule-limits). [`EndConversation`](/docs/en/tools-reference#endconversation-tool-behavior) stays while any other tool remains | `"Bash(git log *)" "Bash(git diff *)" "Edit"` |
| `--effort` | Set the [effort level](/docs/en/model-config#adjust-effort-level) for the current session. Options: `low`, `medium`, `high`, `xhigh`, `max`, or `ultracode`. Available levels depend on the model. `ultracode` requests `xhigh` effort with [ultracode](/docs/en/workflows#let-claude-decide-with-ultracode) turned on, and requires Claude Code v2.1.203 or later. On the main conversation's model, overrides the [`modelSettings`](/docs/en/settings-reference#modelsettings) and [`effortLevel`](/docs/en/settings-reference#effortlevel) settings for this session and doesn't persist | `claude --effort high` |
| `--enable-auto-mode` | Removed in v2.1.111. Auto mode is now in the `Shift+Tab` cycle by default; use `--permission-mode auto` to start in it | `claude --permission-mode auto` |
| `--environment <environment-id>` | Create a new cloud session that runs on the [self-hosted environment](/docs/en/self-hosted-environments) with the given ID. Environment IDs start with `ccpool_`. See [`--environment` dispatch behavior](/docs/en/self-hosted-environments-testing#environment-dispatch-behavior) for dispatch behavior and the flag combinations it rejects. Requires Claude Code v2.1.224 or later | `claude -p "Fix the login bug" --environment ccpool_abc123` |
| `--exclude-dynamic-system-prompt-sections` | Move per-user context, such as the auto memory location, out of the system prompt and into the first user message. Improves prompt-cache reuse across different users and machines running the same task. Only applies with the default system prompt; ignored when `--system-prompt` or `--system-prompt-file` is set. Use with `-p` for scripted, multi-user workloads | `claude -p --exclude-dynamic-system-prompt-sections "query"` |
| `--exec` | Run a shell command as a PTY-backed background job instead of starting a Claude session. Use with `--bg` to launch from the shell | `claude --bg --exec 'pytest -x'` |
| `--fallback-model` | Enable automatic fallback to the specified model(s) when the primary model is overloaded or not available, for example a retired model. Accepts a comma-separated list tried in order. See [Fallback model chains](/docs/en/model-config#fallback-model-chains). To persist a chain across sessions, use the [`fallbackModel` setting](/docs/en/settings-reference#fallbackmodel), which this flag overrides | `claude --fallback-model sonnet,haiku` |
| `--fork-session` | When resuming, create a new session ID instead of reusing the original (use with `--resume` or `--continue`) | `claude --resume abc123 --fork-session` |
| `--forward-subagent-text` | Emit [subagent](/docs/en/sub-agents) text and thinking blocks in the output stream as `assistant` and `user` messages with `parent_tool_use_id` set, so you can reconstruct each subagent's transcript. Without this flag, Claude Code omits the text and thinking blocks of a subagent that runs in the [foreground](/docs/en/sub-agents#run-subagents-in-foreground-or-background). Requires `--print` and `--output-format stream-json`. For nested subagents, forked skills, and the version each needs, see [Follow subagent messages](/docs/en/headless#follow-subagent-messages). The [`CLAUDE_CODE_FORWARD_SUBAGENT_TEXT`](/docs/en/env-vars) environment variable enables the same behavior. Requires Claude Code v2.1.211 or later | `claude -p --output-format stream-json --verbose --forward-subagent-text "query"` |
| `--from-pr` | Open the session picker filtered to sessions linked to a specific pull request. Accepts a PR number, a GitHub or GitHub Enterprise PR URL, a GitLab merge request URL, or a Bitbucket pull request URL. Sessions are linked automatically when Claude creates the pull request | `claude --from-pr 123` |
| `--ide` | Automatically connect to IDE on startup if exactly one valid IDE is available | `claude --ide` |
| `--init` | Run [Setup hooks](/docs/en/hooks#setup) with the `init` matcher before the session (print mode only) | `claude -p --init "query"` |
| `--init-only` | Run [Setup](/docs/en/hooks#setup) and `SessionStart` hooks, then exit without starting a conversation | `claude --init-only` |
| `--include-hook-events` | Include hook lifecycle events in the output stream. `SessionStart` and `Setup` hook events are always included and don't need this flag. Some hook events, such as `Notification`, `SessionEnd`, `PreCompact`, and `PostCompact`, never produce a `hook_started` event, even with this flag. For those events, Claude Code still emits `hook_progress` while a command hook that runs for more than a second produces output, and emits `hook_response` only when a [hook that runs in the background](/docs/en/hooks#run-hooks-in-the-background) finishes. Requires `--output-format stream-json` | `claude -p --output-format stream-json --verbose --include-hook-events "query"` |
| `--include-partial-messages` | Include partial streaming events in output. Requires `--print` and `--output-format stream-json` | `claude -p --output-format stream-json --verbose --include-partial-messages "query"` |
| `--input-format` | Specify input format for print mode (options: `text`, `stream-json`) | `claude -p --input-format stream-json --output-format stream-json --verbose` |
| `--json-schema` | Get validated JSON output matching a JSON Schema after the agent completes its workflow (print mode only). See [structured outputs](/docs/en/agent-sdk/structured-outputs). Claude Code exits with an error on an invalid schema and accepts the `format` keyword as an annotation without client-side validation | `claude -p --json-schema '{"type":"object","properties":{...}}' "query"` |
| `--maintenance` | Run [Setup hooks](/docs/en/hooks#setup) with the `maintenance` matcher before the session (print mode only) | `claude -p --maintenance "query"` |
| `--max-budget-usd` | Stop the run once estimated spend on API calls reaches this amount (print mode only). Claude Code checks the cap against its [client-side cost estimate](/docs/en/agent-sdk/cost-tracking#estimates-not-billing), which can differ from your bill. Spend from [subagents](/docs/en/sub-agents) counts toward the cap. Spend can pass the cap, so [leave headroom](/docs/en/agent-sdk/agent-loop#budget-headroom). When you return to a conversation with `--continue` or `--resume`, totals [restored from earlier runs](/docs/en/agent-sdk/cost-tracking#accumulate-costs-across-multiple-calls) don't count toward it. Once spend reaches the cap, spawning another subagent fails with `Budget limit reached`, and Claude Code stops background subagents that are still running; the cap-enforcement behaviors require Claude Code v2.1.217 or later | `claude -p --max-budget-usd 5.00 "query"` |
| `--max-turns` | Limit the number of agentic turns (print mode only). No limit by default. With `--input-format stream-json`, a message still queued when the limit ends a turn stays queued and starts a new turn with its own limit | `claude -p --max-turns 3 "query"` |
| `--mcp-config` | Load MCP servers from JSON files or strings (space-separated). When you pass this flag with `-p`, Claude Code waits for still-pending servers to connect before running the first turn, up to the [`MCP_TIMEOUT`](/docs/en/env-vars) startup timeout, 30 seconds by default. A server with a [cached tool list](/docs/en/mcp#managing-your-servers) skips the wait. In a [self-hosted environment](/docs/en/self-hosted-environments-configuration#connection-timing), a shorter wait applies instead. The wait requires Claude Code v2.1.221 or later | `claude --mcp-config ./mcp.json` |
| `--metadata <key=value>` | With `--environment`, label the new session for the orchestrator's [`--hook-label`](/docs/en/self-hosted-environments-reference#orchestrator-cli-flags). Repeatable. Don't put secrets in labels. Requires Claude Code v2.1.328 or later | `claude -p "Run the build" --environment ccpool_abc123 --metadata size=large` |
| `--model` | Sets the model for the current session with a [model alias](/docs/en/model-config#model-aliases) such as `sonnet`, `opus`, `haiku`, or `fable`, or a model's full name. Overrides the [`model`](/docs/en/settings-reference#model) setting and [`ANTHROPIC_MODEL`](/docs/en/model-config#setting-your-model) | `claude --model claude-sonnet-5` |
| `--name`, `-n` | Set a display name for the session, shown in `/resume` and the terminal title. You can resume a named session with `claude --resume <name>`. [`/rename`](/docs/en/sessions#name-your-sessions) changes the name mid-session and also shows it on the prompt bar | `claude -n "my-feature-work"` |
| `--no-chrome` | Disable [Chrome browser integration](/docs/en/chrome) for this session | `claude --no-chrome` |
| `--no-session-persistence` | In print mode only, skip writing the session's transcript to disk, so you can't resume the session. Some session files are [still saved to disk](/docs/en/claude-directory#plaintext-storage) | `claude -p --no-session-persistence "query"` |
| `--output-format` | Specify output format for print mode (options: `text`, `json`, `stream-json`) | `claude -p "query" --output-format json` |
| `--permission-mode` | Begin in a specified [permission mode](/docs/en/permission-modes). Accepts `default`, `acceptEdits`, `plan`, `auto`, `dontAsk`, `bypassPermissions`, or `manual` as an alias for `default`. Overrides `defaultMode` from settings files. Without this flag or `--dangerously-skip-permissions`, see [which permission mode a session starts in](/docs/en/permission-modes#which-mode-a-session-starts-in) | `claude --permission-mode plan` |
| `--permission-prompt-tool` | Specify an MCP tool to handle permission prompts in non-interactive mode. Pass the full name, such as `mcp__<server>__<tool>`, of a tool on an MCP server that the run loads. Claude Code waits for that tool's MCP server to connect before running the first turn, up to the [`MCP_TIMEOUT`](/docs/en/env-vars) startup timeout, 30 seconds by default. See [what the tool must return](/docs/en/errors#permission-prompt-tool-returned-an-invalid-result). The prompt tool can't approve an MCP tool marked as [requiring user interaction](/docs/en/mcp#require-approval-for-a-specific-tool): Claude Code converts an `allow` result for one to a deny. This restriction requires Claude Code v2.1.199 or later | `claude -p --mcp-config ./mcp.json --permission-prompt-tool mcp__permissions__approve "query"` |
| `--permission-prompts` | Set who answers permission prompts in print mode. With the default `host`, Claude Code sends them to the Agent SDK host or the `--permission-prompt-tool` tool. Pass `none` when nobody can answer, and Claude Code denies them instead. See [Turn off permission prompts in unattended runs](/docs/en/headless#turn-off-permission-prompts-in-unattended-runs) | `claude -p --permission-prompts none "query"` |
| `--plugin-dir` | Load a plugin from a directory or `.zip` archive, or several from a [folder of plugins](/docs/en/plugins/create#load-a-directory-or-archive-for-one-session), for this session only. Repeat the flag for each path: `--plugin-dir A --plugin-dir B.zip` | `claude --plugin-dir ./my-plugin` |
| `--plugin-url` | Fetch a plugin `.zip` archive from a URL for this session only. Repeat the flag for multiple plugins, or pass space-separated URLs in a single quoted value | `claude --plugin-url https://example.com/plugin.zip` |
| `--print`, `-p` | Print response without interactive mode (see [Agent SDK documentation](/docs/en/agent-sdk/overview) for programmatic usage details). For `--resume` on a background session that is still running, see [Resume a running background session](/docs/en/sessions#resume-a-running-background-session) | `claude -p "query"` |
| `--prompt-suggestions` | Emit a `prompt_suggestion` message with a predicted next user prompt after each turn that generates one; very short conversations can produce none. Requires `--print`, `--output-format stream-json`, and `--verbose`. See [Prompt suggestions](/docs/en/interactive-mode#prompt-suggestions) | `claude -p --prompt-suggestions --output-format stream-json --verbose "query"` |
| `--ref <branch>` | With `--environment`, base the new session's checkout on a named ref. Requires Claude Code v2.1.224 or later | `claude -p "Run the smoke test" --environment ccpool_abc123 --ref main` |
| `--remote` | Deprecated alias for `--cloud`, including the existing-session form | `claude --remote "Fix the login bug"` |
| `--remote-control`, `--rc` | Start an interactive session with [Remote Control](/docs/en/remote-control#start-a-remote-control-session) enabled so you can also control it from claude.ai or the Claude app. Optionally pass a name for the session | `claude --remote-control "My Project"` |
| `--remote-control-session-name-prefix <prefix>` | Prefix for auto-generated [Remote Control](/docs/en/remote-control) session names when no explicit name is set. Defaults to your machine's hostname, producing names like `myhost-graceful-unicorn`. Set `CLAUDE_REMOTE_CONTROL_SESSION_NAME_PREFIX` for the same effect | `claude remote-control --remote-control-session-name-prefix dev-box` |
| `--replay-user-messages` | Re-emit [most user messages](/docs/en/agent-sdk/typescript#sdkusermessagereplay) from stdin back on stdout for acknowledgment. Requires `--input-format stream-json` and `--output-format stream-json` | `claude -p --input-format stream-json --output-format stream-json --verbose --replay-user-messages` |
| `--restricted` | Restricted mode for evaluation harnesses: removes WebFetch and built-in tools that run commands or code. Hooks, plugins, and MCP servers you pass with flags can still run commands. To keep a removed tool, name it individually in `--tools`. Confines built-in file tools to the [working directories](/docs/en/permissions#working-directories) and some of Claude Code's own files, loads only [managed settings](/docs/en/managed-settings) and `--settings`, and refuses [`bypassPermissions`](/docs/en/permission-modes#skip-all-checks-with-bypasspermissions-mode) and [new cloud sessions](/docs/en/errors#cloud-sessions-cannot-be-created-from-a-restricted-session). Requires v2.1.248 or later | `claude --restricted -p "query"` |
| `--resume`, `-r` | Resume a specific session by ID or name, or show an interactive picker to choose a session. In place of an ID, you can pass the absolute path to a session's `.jsonl` [transcript file](/docs/en/sessions#where-transcripts-are-stored). See [Where the session picker looks](/docs/en/sessions#where-the-session-picker-looks) and [Resume a running background session](/docs/en/sessions#resume-a-running-background-session) | `claude --resume auth-refactor` |
| `--safe-mode` | Start with your customizations disabled to troubleshoot a broken configuration. Authentication, model selection, built-in tools, and permissions work normally, which differs from [`--bare`](/docs/en/headless#start-faster-with-bare-mode). [Some managed configuration stays on](/docs/en/debug-your-config#test-against-a-clean-configuration). Useful for checking whether a customization is what triggers [automatic model fallback](/docs/en/model-config#automatic-model-fallback). Sets [`CLAUDE_CODE_SAFE_MODE`](/docs/en/env-vars) | `claude --safe-mode` |
| `--session-id` | Use a specific session ID for the conversation (must be a valid UUID) | `claude --session-id "550e8400-e29b-41d4-a716-446655440000"` |
| `--setting-sources` | Comma-separated list of setting sources to load (`user`, `project`, `local`). See [agent view](/docs/en/agent-view#what-carries-over-when-you-background) and [agent teams](/docs/en/agent-teams#context-and-communication) for the sessions you start from this one that inherit the list | `claude --setting-sources user,project` |
| `--settings` | Path to a settings JSON file or an inline JSON string. Values you set here override the same keys in your `settings.json` files for this session, but [most lists merge](/docs/en/settings#lists-merge-instead-of-overriding) with theirs. Keys you omit keep their file-based values. The file must be a regular file no larger than 2 MiB. See [settings precedence](/docs/en/settings#settings-precedence) | `claude --settings ./settings.json` |
| `--strict-mcp-config` | Skip the MCP servers configured in places such as `.mcp.json`, `~/.claude.json`, or a plugin, and load the ones you pass with `--mcp-config`. Claude Code can still load the built-in `claude-artifacts` server that Claude uses to publish [artifacts](/docs/en/artifacts), unless [artifacts are turned off](/docs/en/artifacts#disable-artifacts) for the session. See [Exclusive control with managed-mcp.json](/docs/en/managed-mcp#exclusive-control-with-managed-mcp-json) for what the flag does under a managed MCP file | `claude --strict-mcp-config --mcp-config ./mcp.json` |
| `--system-prompt` | Replace the entire system prompt with custom text | `claude --system-prompt "You are a Python expert"` |
| `--system-prompt-file` | Load system prompt from a file, replacing the default prompt | `claude --system-prompt-file ./custom-prompt.txt` |
| `--system-prompt-snapshot` | Pass `off` to rebuild the system prompt on every request instead of reusing the prompt [recorded on the conversation's first request](#system-prompt-flags-in-resumed-conversations), for example while you iterate on `--append-system-prompt` text across `--continue` runs. Requires Claude Code v2.1.257 or later | `claude --system-prompt-snapshot off` |
| `--teleport` | Resume a [cloud session](/docs/en/claude-code-on-the-web) in your local terminal | `claude --teleport` |
| `--teammate-mode` | Set how [agent team](/docs/en/agent-teams) teammates display: `in-process` (default), `auto`, `tmux`, or `iterm2`. Overrides the [`teammateMode`](/docs/en/settings-reference#teammatemode) setting for this session. See [Choose a display mode](/docs/en/agent-teams#choose-a-display-mode) | `claude --teammate-mode auto` |
| `--tmux` | Create a tmux session for the worktree. Requires `--worktree`. Uses iTerm2 native panes when available; pass `--tmux=classic` for traditional tmux | `claude -w feature-auth --tmux` |
| `--tools` | Restrict Claude's built-in tools in a session that runs on the machine where you start it. Use `""` to disable all, `"default"` for the default set, or tool names like `"Bash,Edit,Read"`. On macOS, Linux, and WSL, the default set [omits `Glob` and `Grep`](/docs/en/tools-reference#glob-tool-behavior). To opt in to [task-tracking tools](/docs/en/tools-reference#task-tool-availability), name them. The flag doesn't affect MCP tools. To deny them, use `--disallowedTools "mcp__*"`. [`EndConversation`](/docs/en/tools-reference#endconversation-tool-behavior) stays while any other tool remains | `claude --tools "Bash,Edit,Read"` |
| `--verbose` | Enable verbose logging, shows full turn-by-turn output. Overrides the [`viewMode`](/docs/en/settings-reference#viewmode) setting for this session | `claude --verbose` |
| `--version`, `-v` | Output the version number | `claude -v` |
| `--worktree`, `-w` | Start Claude in an isolated [git worktree](/docs/en/worktrees) at `<repo>/.claude/worktrees/<name>`. If you don't give a name, Claude Code generates one. Pass `#<number>`, a GitHub pull request URL, or a GitLab merge request URL to [fetch that PR or MR from `origin` and branch the worktree from it](/docs/en/worktrees#branch-from-a-pull-request) | `claude -w feature-auth` |

### System prompt flags

Claude Code provides five flags for customizing the system prompt. Four set its text, and with `--system-prompt-snapshot` you control whether a conversation keeps the text it started with. All five work in both interactive and non-interactive modes.

| Flag | Behavior | Example |
| :- | :- | :- |
| `--system-prompt` | Replaces the entire default prompt | `claude --system-prompt "You are a Python expert"` |
| `--system-prompt-file` | Replaces with file contents | `claude --system-prompt-file ./prompts/review.txt` |
| `--append-system-prompt` | Appends to the default prompt | `claude --append-system-prompt "Always use TypeScript"` |
| `--append-system-prompt-file` | Appends file contents to the default prompt | `claude --append-system-prompt-file ./style-rules.txt` |
| `--system-prompt-snapshot` | With `off`, rebuilds the prompt on every request. With `on`, the default, reuses a recorded prompt where [recording applies](#system-prompt-flags-in-resumed-conversations) | `claude --append-system-prompt "Draft rules" --system-prompt-snapshot off` |

You can combine these flags. To replace the default prompt and still append your own text, pass `--append-system-prompt` or `--append-system-prompt-file` together with `--system-prompt` or `--system-prompt-file`. With Claude Code v2.1.283 or later, you can also pass a flag together with its own file form, such as `--append-system-prompt` with `--append-system-prompt-file`, and Claude Code uses both.

For example, run the following in your shell to append both a style guide from a file and one extra instruction:

```bash theme={null}
claude -p --append-system-prompt-file ./style.md --append-system-prompt "Always reply in French" "Summarize README.md"
```

Claude receives the default system prompt followed by the contents of `style.md`, a blank line, and then `Always reply in French`. The file's contents come first even if you pass `--append-system-prompt` before `--append-system-prompt-file`.

When the replacement text combines instructions that are the same on every run with context that changes per run, add a line containing only `__SYSTEM_PROMPT_DYNAMIC_BOUNDARY__` between the instructions and the context. The text above that line gets its own [cache breakpoint](https://platform.claude.com/docs/en/build-with-claude/prompt-caching#explicit-cache-breakpoints). Requires Claude Code v2.1.275 or later. For setups that need v2.1.334 or later, see [Cache the static part of a custom prompt](/docs/en/agent-sdk/modifying-system-prompts#cache-the-static-part-of-a-custom-prompt).

Choose based on whether Claude Code's default identity still fits your task. Use an append flag when Claude should remain a coding assistant that also follows your extra rules: per-invocation instructions, output formatting, or domain context for a `-p` script. Appending preserves the default tool guidance, safety instructions, and coding conventions, so you only supply what differs. Use a replacement flag when the surface, identity, or permission model differs from Claude Code's, like a non-coding agent in a pipeline that no human watches. Replacing drops all of the default prompt, including tool guidance and safety instructions, so you take responsibility for whatever your task still needs.

For persistent personas you can switch between and share across a project, use [output styles](/docs/en/output-styles). For project conventions Claude should always follow, use [CLAUDE.md](/docs/en/memory). The [Agent SDK guide on system prompts](/docs/en/agent-sdk/modifying-system-prompts#decide-on-a-starting-point) covers the same decision in more depth.

#### System prompt flags in resumed conversations

By default, Claude Code builds the system prompt once, on a conversation's first request, with the text from any system prompt flags applied, and records it in the session. Until the conversation is compacted, every later request uses that recorded prompt, including after you return to the conversation with `--resume` or `--continue`. If you pass different system prompt flag text, or none, on that later launch, it takes effect once the conversation is compacted or when you start a new conversation.

Outside of [cloud sessions](/docs/en/cloud-environments), if you start Claude Code in [bare mode](/docs/en/headless#start-faster-with-bare-mode) by passing `--bare` or setting `CLAUDE_CODE_SIMPLE=1`, recording stays off unless you pass `--system-prompt-snapshot on`. Before v2.1.268, sessions that don't [fetch feature flags](/docs/en/env-vars#features-that-need-feature-flag-fetching), including sessions on Amazon Bedrock, Google Cloud's Agent Platform, and Microsoft Foundry, rebuilt the prompt on every request and `--system-prompt-snapshot` had no effect.

To rebuild the prompt on every request instead, for example while you iterate on its wording across `--continue` runs, pass `--system-prompt-snapshot off`. Before v2.1.265, passing any of the system prompt flags also turned recording off unless you passed `--system-prompt-snapshot on`.

## See also

* [Chrome extension](/docs/en/chrome) - Browser automation and web testing
* [Interactive mode](/docs/en/interactive-mode) - Shortcuts, input modes, and interactive features
* [Quickstart guide](/docs/en/quickstart) - Getting started with Claude Code
* [Common workflows](/docs/en/common-workflows) - Advanced workflows and patterns
* [Settings](/docs/en/settings) - Configuration options
* [Agent SDK documentation](/docs/en/agent-sdk/overview) - Programmatic usage and integrations