# Run tool calls from code with Code Mode
Source: https://code.claude.com/docs/en/code-mode

Try Code Mode, an experimental feature in which Claude writes JavaScript that makes several tool calls in one step.

Code Mode changes how Claude uses its [tools](/docs/en/tools-reference). Without Code Mode, Claude asks for tool calls such as Bash, Read, or Edit directly and reads each result before it decides what to do next. With Code Mode, Claude writes a piece of JavaScript that makes the tool calls, and Claude Code runs that code in your session.

> [!NOTE]
>
> Code Mode is experimental and off by default. It may change or be removed in any release. To share feedback, run `/feedback`.

## How Code Mode works

In a Code Mode session, you still describe your task in a prompt, and Claude writes JavaScript to carry it out. One piece of code can run commands in parallel, use one result in the next call, and return the part of the output that Claude needs to read.

For example, if you ask Claude to raise a retry limit, Claude might write this code to find the file, edit it, and run the tests. The last line returns the file's path and the test output to Claude:

```javascript theme={null}
const files = await $`rg -l "function retryPolicy" src`.text();
const target = files.trim().split("\n")[0];
await edit(target, "maxAttempts: 3", "maxAttempts: 5");
({ edited: target, tests: $`npm test -- retryPolicy`.nothrow() });
```

In the conversation, you see the tool calls, such as the edit's diff, and not the code. To read the code, press `Ctrl+O` to open the [transcript viewer](/docs/en/interactive-mode#transcript-viewer). Each piece of code appears there as a collapsed **Code** row, with a hint for how to expand it.

### When to use Code Mode

Try Code Mode on tasks that take many related tool calls, such as:

* A change that repeats across many files
* A search whose results need filtering before Claude reads them
* Several independent commands that can run at the same time

### Code Mode limitations

Before you turn on Code Mode, check that you can accept these limits:

* **Resuming**: you can resume a Code Mode session only with Code Mode on. After a Code Mode session has run with a Claude subscription or a Console account, you can't resume it on a cloud provider such as Amazon Bedrock
* **Auto mode**: auto mode's classifier [reviews the code, not each tool call](#permission-checks)
* **Long-running code**: unless [code can run in the background](#long-running-code), you wait for it to finish, and it stops after ten minutes
* **Connectors**: you can't use [file transfers](/docs/en/mcp#send-files-to-a-connector) to send files
* **Hooks**: by default, expect a [refused tool call](#tool-call-refused-by-a-hook) when a `PreToolUse` hook doesn't finish, and a [call that can still run](#tool-call-ran-after-a-hook-failed) when the hook fails another way
* **Unavailable features**: you can't use [Remote Control](/docs/en/remote-control), [Claude in Chrome](/docs/en/chrome), [computer use](/docs/en/computer-use), or [MCP events](/docs/en/mcp#mcp-events)
* **Moving the session**: you can't move the session to the Desktop app or turn it into a [background session](/docs/en/agent-view), and `/fork` can't start a background copy

## Requirements

* **Version**: Claude Code v2.1.323 or later, on either [release channel](/docs/en/setup#configure-release-channel). An older version starts without Code Mode, with or without the reason `it isn't open to your account yet`
* **Account or provider**: a Claude subscription, a Console account, or a [cloud provider](/docs/en/feature-availability#availability-by-model-provider) such as Amazon Bedrock, Google Cloud's Agent Platform, or Microsoft Foundry. With a cloud provider, you need v2.1.331 or later. You can't use Code Mode through a [gateway](/docs/en/gateways) or with Claude for Government. If you reach a cloud provider with an [Enterprise Admin Console sign-in](/docs/en/authentication#log-in-to-claude-code), you need Agent Platform, or Amazon Bedrock without the [Mantle endpoint](/docs/en/amazon-bedrock#use-the-mantle-endpoint)
* **Organization**: your organization doesn't use the [HIPAA configuration](/docs/en/hipaa-setup)
* **Model**: Claude Opus 5.5, Sonnet 5.5, Haiku 5.5, Fable 5.2, or a later model. If you select the model by a deployment name or an application inference profile, ask whoever manages that name whether it points to one of these models
* **Surface**: an interactive `claude` session in a terminal. Code Mode doesn't work with the VS Code panel, the Desktop app, or cloud sessions
* **Agent teams**: to use Code Mode with [agent teams](/docs/en/agent-teams) on, you need v2.1.326 or later. Teammates run in Code Mode in the default [in-process display mode](/docs/en/agent-teams#choose-a-display-mode), and start without it in split panes
* **Mods**: to use Code Mode with a [mod](/docs/en/plugins/mods/overview) that hooks tool calls, you need v2.1.327 or later. If you're on the `stable` channel and an update doesn't reach that version, [switch to `latest`](/docs/en/setup#configure-release-channel)
* **Telemetry settings**: to use Code Mode with [feature-flag fetching off](/docs/en/env-vars#features-that-need-feature-flag-fetching) or [OpenTelemetry](/docs/en/monitoring-usage) events and metrics on, you need v2.1.329 or later. With [tracing](/docs/en/monitoring-usage#traces-beta) on, you need v2.1.333 or later
* **Installation**: the [native build](/docs/en/setup) of Claude Code
* **Windows**: [Git for Windows](https://git-scm.com/downloads/win) is installed

You also can't start Code Mode with some settings on, such as an API key helper on a direct connection to Anthropic. For the fix for each, see [Code Mode doesn't start](#code-mode-doesnt-start).

## Try Code Mode

Turn on Code Mode, give Claude a task, and look at the code that Claude wrote.

**1. Check your version**

Run `claude --version`. If the version is older than the one you [need for your setup](#requirements), run `claude update`. If you're on the `stable` channel and the update doesn't reach that version, wait for `stable` to catch up or [switch to `latest`](/docs/en/setup#configure-release-channel).

**2. Start Claude Code with Code Mode on**

Set the [`CLAUDE_CODE_EXPERIMENTAL_CODE_MODE`](/docs/en/env-vars#variables) environment variable to `1`. To try Code Mode, set it in your shell. To turn on Code Mode for every new session, set it in your user settings.

> [tab] macOS, Linux, WSL
>
> ```bash theme={null}
> CLAUDE_CODE_EXPERIMENTAL_CODE_MODE=1 claude
> ```

> [tab] Windows PowerShell
>
> ```powershell theme={null}
> $env:CLAUDE_CODE_EXPERIMENTAL_CODE_MODE = "1"
> claude
> ```

> [tab] settings.json
>
> Save this `env` block in `~/.claude/settings.json` and start `claude`:
>
> ```json theme={null}
> {
>   "env": {
>     "CLAUDE_CODE_EXPERIMENTAL_CODE_MODE": "1"
>   }
> }
> ```
>
> Claude Code [ignores this variable in a project's settings files](/docs/en/settings-reference#variables-claude-code-ignores-in-env), so a repository you clone can't turn on Code Mode for you.

**3. Confirm that you want Code Mode**

Claude Code asks you to confirm before your first Code Mode session. Select **Yes, turn on Code Mode**.

This line near the top of the session means that Code Mode is on:

```text theme={null}
Code Mode (experimental) is on · this session can be resumed only with Code Mode on
```

If you see this line instead, Code Mode is off in this session:

```text theme={null}
Code Mode (experimental) will be on after you quit and start Claude Code again the same way. This session uses the ordinary tools.
```

To turn on Code Mode, exit Claude Code and start it again as you did in the previous step. Then look for the `is on` line.

If you see a different line or none, see [Code Mode doesn't start](#code-mode-doesnt-start).

**4. Give Claude a task with many tool calls**

In a project you know, send a prompt such as this one:

```text theme={null}
Read every Markdown file in this project and list the links that point to local files that don't exist.
```

**5. Read the code Claude wrote**

Press `Ctrl+O` and expand a **Code** row to see the JavaScript behind the tool calls. Press `Ctrl+O` again to return to the conversation.

> [!WARNING]
>
> To resume a Code Mode session later, keep `CLAUDE_CODE_EXPERIMENTAL_CODE_MODE` set to `1` when you run `claude --continue` or `claude --resume`. With Code Mode off, Claude Code refuses to resume the session. Sessions that you started without Code Mode resume without Code Mode, even with the variable set.

### Use Code Mode in subagents

If your [subagent](/docs/en/sub-agents) has a `tools` list, add [`REPL`](/docs/en/tools-reference) to the list so that the subagent uses Code Mode:

```yaml theme={null}
tools: Read, Bash, REPL
```

### Turn off Code Mode

Remove `CLAUDE_CODE_EXPERIMENTAL_CODE_MODE` from your shell, `~/.claude/settings.json`, and any `--settings` file, then start a new session. You can also keep the variable and change its value to `0` in any of them. With a `0` in one place, Code Mode stays off even if you set `1` in another.

### Block Code Mode for your organization

Add `CLAUDE_CODE_EXPERIMENTAL_CODE_MODE` with the value `0` to your [managed settings](/docs/en/managed-settings) so that nobody in your organization can use Code Mode:

```json theme={null}
{
  "env": {
    "CLAUDE_CODE_EXPERIMENTAL_CODE_MODE": "0"
  }
}
```

> [!WARNING]
>
> If you already deploy a policy through MDM or a managed settings file, add the variable to its `env` block, and to any [server-managed settings](/docs/en/server-managed-settings) that already deliver a policy. If you put the variable in a new [higher-ranked source](/docs/en/managed-settings#how-claude-code-combines-managed-sources), such as server-managed settings, Claude Code ignores your existing policy's permission rules and most of its other settings [by default](/docs/en/managed-settings#compose-every-managed-source).
>
> If your MDM policy or file sets a [policy helper](/docs/en/managed-settings#compute-the-policy-with-a-helper-program), also add the variable to the `env` block of each [`managedSettings` object](/docs/en/settings-reference#write-the-helper-output) that the helper already outputs.

If your users can connect through a cloud provider, deploy the variable through [MDM or a managed settings file](/docs/en/managed-settings#delivery-mechanisms). A user who sets a provider variable such as `CLAUDE_CODE_USE_BEDROCK` in their shell or user settings can start Code Mode without receiving [server-managed settings](/docs/en/server-managed-settings#platform-availability).

Users who are in a Code Mode session stay in it until they exit or restart Claude Code. After that, your users start without Code Mode and can't resume their Code Mode sessions while the `0` is in place. You can't turn on Code Mode for your users from managed settings.

### Monitor Code Mode with OpenTelemetry

If you collect [OpenTelemetry events](/docs/en/monitoring-usage#events), your backend receives `tool_decision` and `tool_result` events for the tool calls in the code that Claude writes, under each tool's usual name, such as `Bash`. Update your queries and settings for these calls:

* **Find calls from code**: filter on `tool_use_id` values that start with `repl_` or `toolu_cc_`. The `REPL` tool, which runs the code, has events of its own without either prefix
* **Read classifier verdicts**: in auto mode, a call that the classifier's [review of the code](#permission-checks) covers has no `classifier_verdict`. Look for the verdict on the `REPL` tool's `tool_decision` events that have that call's `request_id`. If you find more than one, the events don't show which piece of code made the call
* **Keep secrets out of your backend**: code can read a value, such as a token in a file, and pass it to another call. Leave `OTEL_LOG_TOOL_DETAILS` unset if your backend shouldn't receive those values

#### Trace calls from code

On v2.1.333 or later, look for calls from code under the `claude_code.tool.execution` span of the `REPL` call that ran the code. These calls have the same [span types](/docs/en/monitoring-usage#span-hierarchy) as a call that Claude makes directly. Before your users turn on Code Mode, decide what you export and what you audit from:

* **Keep tool output out of your backend**: code can read far more than it shows Claude. Leave `OTEL_LOG_TOOL_CONTENT` unset if your backend shouldn't receive what calls from code return. In that case, also leave `OTEL_LOG_TOOL_DETAILS`, `OTEL_LOG_RAW_API_BODIES`, `OTEL_LOG_ASSISTANT_RESPONSES`, and `OTEL_LOG_USER_PROMPTS` unset, because each can send parts of that output
* **Audit from events**: after code makes many calls, you can lose spans if Claude Code exits right away or your collector falls behind. Export [events](/docs/en/monitoring-usage#events) too and audit from those. To avoid losing events as well, run a collector that responds quickly and accepts large requests

## Permissions and long-running code

Your permission mode decides how the code that Claude writes is checked and whether you can talk to Claude while the code runs.

### Permission checks

In auto and `bypassPermissions` modes, code can run from start to finish without a permission prompt. Some calls still prompt you, such as the [actions no mode auto-approves](/docs/en/permission-modes#actions-no-mode-auto-approves).

To control tool calls in the code, write `deny` and `ask` [permission rules](/docs/en/permissions) and [`PreToolUse` hooks](/docs/en/hooks#pretooluse) under the tool's usual name, such as `Bash` or an [MCP tool's name](/docs/en/permissions#mcp). Beyond rules and hooks, a classifier reviews the code in auto mode, and you answer prompts in the modes that ask:

* **[Auto mode](/docs/en/permission-modes#eliminate-prompts-with-auto-mode)**: the classifier reviews each piece of code before it runs, not each tool call. It doesn't see values computed at run time, such as a path taken from search output, so keep rules or hooks for calls you must control. You can still be [prompted for some calls](#permission-prompt-with-a-countdown), such as calls in code that you approved yourself after repeated classifier blocks
* **Other [permission modes](/docs/en/permission-modes)**: you're prompted for each tool call that would prompt you in that mode

If you have a `PreToolUse` hook that allows or blocks shell commands, make it check each part of a command, as [Bash rules do](/docs/en/permissions#compound-commands). In Code Mode, a `git push` in a folder named `app` can reach your hook as `cd 'app' && git push`.

To check the code itself, write a `PreToolUse` hook that matches `REPL`, the tool that runs the code, and read the JavaScript from `tool_input.code`. To check what the code returns, see [Check code output with a hook](#check-code-output-with-a-hook).

> [!WARNING]
>
> Bash rules match command text, so Claude can run a denied command [in a form the rule doesn't match](/docs/en/permissions#bash-rule-limits), with or without Code Mode. For limits that don't depend on command text, see [sandboxing](/docs/en/sandboxing).

#### Check file searches from code

If you check file searches with `Bash` rules or hooks, cover the [`Grep` and `Glob` tools](/docs/en/tools-reference#glob-tool-behavior) too, because by default code can search with them without running a `Bash` command. Add the same kind of check that you use for `Bash`:

* **Hook**: use the matcher `Grep|Glob` and read [those tools' input](/docs/en/hooks#pretooluse-input), such as `pattern` and the optional `path`
* **Rules for the whole tool**: add `Grep` and `Glob` to your `ask` rules to require approval, or to your `deny` rules to remove both tools
* **Rule for a path**: in place of a [`Grep` or `Glob` path rule](/docs/en/permissions#path-rules-that-never-match), write a `Read` deny rule such as `Read(./secrets/**)`, and check [what `Read` rules cover](/docs/en/permissions#what-read-and-edit-rules-cover)

#### Require approval for a command

To see a prompt for a specific command in auto or `bypassPermissions` mode, add an `ask` rule for it. You're prompted for the [forms of the command that the rule matches](/docs/en/permissions#bash-rule-limits). To be prompted for commands that start with `git push`, save this rule in `~/.claude/settings.json`:

```json theme={null}
{
  "permissions": {
    "ask": ["Bash(git push *)"]
  }
}
```

To test the rule, start a new session in auto mode in a repository with no remote, and ask Claude to run `git push origin main`. You see a prompt for that command.

#### Approve each piece of code first

To read and approve code before it starts, add an `ask` rule for `REPL`, the tool that runs the code. Save this rule in `~/.claude/settings.json`:

```json theme={null}
{
  "permissions": {
    "ask": ["REPL"]
  }
}
```

To test the rule, start a new session and give Claude a task. You see a prompt that doesn't include the code. To read the code before you answer, press `Ctrl+O`, expand the **Code** row, and press `Ctrl+O` again to return. From the main conversation, you don't see a [subagent](/docs/en/sub-agents)'s code in that view.

If you approve in auto mode, the code starts even when the classifier would have blocked it, and its project edits and read-only commands run without a prompt. If Claude reports that the code can't start a subagent, remove the rule.

#### Answer a permission prompt while code runs

To stop the code at a prompt for one of its tool calls, answer **No** without a comment. These results apply to prompts that aren't labeled as coming from a subagent:

* **No, or `Esc`**: the code stops, and changes from calls that already finished stay in place
* **No, with a [comment](/docs/en/permissions#add-a-comment-when-you-answer-a-permission-prompt)**: the call is refused, and the code can continue with its other calls

### Limit shell commands with the sandbox

Your [sandbox](/docs/en/sandboxing) settings apply to the shell commands that code runs. The JavaScript itself and its file, web, and MCP tool calls run [outside the sandbox](/docs/en/sandbox-reference#what-runs-outside-the-sandbox). To isolate the JavaScript and those calls too, run Claude Code in a [container or virtual machine](/docs/en/sandbox-environments).

To keep commands in the sandbox when code requests to run them unsandboxed, turn on [strict sandbox mode](/docs/en/sandbox-setup#turn-off-the-retry-with-strict-sandbox-mode). In auto mode, the classifier reviews the code that makes the request, and the command has no separate review.

### Long-running code

While code runs a long build or test, Claude either waits for it or lets it continue in the background:

* **Waiting**: Claude answers after the code finishes, and the code stops after ten minutes. In Manual and `acceptEdits` [modes](/docs/en/permission-modes#available-modes), time you spend at a tool's permission prompt doesn't count toward the ten minutes. Before v2.1.328, that time counted.
* **Background**: you can keep talking to Claude, and the code can run for up to two hours

For background code, start your session in auto or `bypassPermissions` mode. If Claude still waits, check your current mode and how you started the session:

* **You're on a version before v2.1.328 and picked the session from the `claude --resume` list**: exit, [update Claude Code](/docs/en/setup#update-claude-code), then run the same `claude --resume` command with Code Mode on. To stay on your version, replace `--resume` with `--continue`. If Claude still waits after the update, start a new session in auto mode
* **You passed tool names to `--tools`**: start a new session in auto mode, with Code Mode on and without that flag
* **The session first started in auto or `bypassPermissions` mode**: press `Shift+Tab` until you're back in that mode. If that doesn't help, exit, then run `claude --continue --permission-mode auto` with Code Mode on
* **The session first started in another mode**: if [auto mode is available](/docs/en/permission-modes#eliminate-prompts-with-auto-mode) to you, exit, then run `claude --permission-mode auto` with Code Mode on to start a new session. On v2.1.331 or later, Claude can keep waiting if you resume the old session instead

### Stop code in progress

To stop code while Claude is responding or waiting for the code, press `Esc`. To stop background code after Claude finishes responding, run [`/tasks`](/docs/en/commands#all-commands) in the session, select the running task, and press `x`.

After you stop the code, check `/tasks` for [subagents](/docs/en/sub-agents), [shell commands](/docs/en/interactive-mode#background-bash-commands), and [MCP calls](/docs/en/mcp#automatic-backgrounding-of-long-tool-calls) that the code started and that are still running. To stop one, select it and press `x`.

### Check code output with a hook

To check or redact what the code returns, write a [`PostToolUse` hook](/docs/en/hooks#posttooluse) that matches `REPL`, the tool that runs the code. The same hook runs when [background code](#long-running-code) finishes and when code throws an error.

#### Read code output in the hook

In your `PostToolUse` hook, read the output from `tool_response`, which has fields such as these:

```json theme={null}
{
  "code": "(await $`cat notes.txt`.text())",
  "result": "deploy token: abc123",
  "stdout": "",
  "stderr": "",
  "toolsUsed": ["Bash"]
}
```

#### Redact code output

To hide part of the output, return a changed copy of `tool_response` as [`updatedToolOutput`](/docs/en/hooks#posttooluse-decision-control), and build the copy this way:

* **Change the text**: redact `result`, `stdout`, `stderr`, and `error`. Handle a `result` that's missing or `null`, and expect `error` only when the code failed or was stopped
* **Keep the shape**: return the `code`, `stdout`, and `stderr` fields as strings, and return the `error` field as a string or omit it. If you break this shape, Claude can get the unredacted output
* **Remove images, PDFs, and page errors**: to hide `images`, `documents`, or `imagePagesFailed`, set that field to `[]` and return the copy each time the hook runs. The `imagePagesFailed` field lists the file path and error for each PDF page that couldn't be shown
* **Remove the path to long output**: on v2.1.331 or later, omit `uncutOutputNote` from the copy. The field gives Claude a path to the uncut text

To hide the deploy token in the `notes.txt` result, print this JSON:

```json theme={null}
{
  "hookSpecificOutput": {
    "hookEventName": "PostToolUse",
    "updatedToolOutput": {
      "code": "(await $`cat notes.txt`.text())",
      "result": "deploy token: REDACTED",
      "stdout": "",
      "stderr": "",
      "toolsUsed": ["Bash"]
    }
  }
}
```

To test the hook, create a file that contains a value your hook redacts. Then start a Code Mode session, and ask Claude to read and quote the file. Type the path without `@`, and check that Claude's reply shows your replacement text.

> [!WARNING]
>
> Don't rely on this hook to hide a value in a refused tool call's input, such as a Bash command. The `refusedCalls` field can repeat that input, and Claude reads it unchanged.

#### Redact when your hook blocks or hits an error

Return a changed copy of `tool_response` as `updatedToolOutput` even when your hook blocks or hits an error:

* **Your hook blocks**: print the [redacted copy](#redact-code-output) in the same JSON as [`"decision": "block"`](/docs/en/hooks#posttooluse-decision-control). Without the copy, Claude still reads the original output
* **Your hook hits an error**: catch the error, and print a copy with placeholder text in the fields that you redact. If the hook crashes, times out, or prints invalid JSON, Claude gets the original output

#### Move a check from a `UserPromptSubmit` hook

If you check code output in a [`UserPromptSubmit` hook](/docs/en/hooks#userpromptsubmit), move that check to your `PostToolUse` hook. On v2.1.328 or later, `UserPromptSubmit` hooks don't receive code output, even when an administrator sets them in [managed settings](/docs/en/managed-settings).

## Troubleshooting

### Code Mode doesn't start

`Code Mode (experimental) isn't available` near the top of the session means that Claude Code started without Code Mode. The reason follows on the same line, and `/status` shows it too. Find the reason in this table, make the change, and start a new session. For a reason that isn't listed, check the [requirements](#requirements).

| Reason includes | What to do |
| :- | :- |
| `it isn't open to your account in this version` or `it isn't open to your account yet` | If your version is older than v2.1.323, [update](#try-code-mode). Otherwise, check your network connection and start again. If the reason stays, try again another day |
| `Anthropic has turned it off for now` | [Update Claude Code](/docs/en/setup#update-claude-code), or start again later |
| `it only works directly with the Anthropic API` or `it only works with the Anthropic API` | If you use a cloud provider without a gateway, [update Claude Code](/docs/en/setup#update-claude-code) to v2.1.331 or later. If you use a gateway, follow the next row |
| `it isn't offered yet through a gateway or proxy` | If your administrator set up the [gateway](/docs/en/gateways), you need it, or you use Claude for Government, [turn off Code Mode](#turn-off-code-mode) to stop seeing the line. Otherwise, remove [the gateway's settings](/docs/en/llm-gateway-connect) and key, and connect directly. You can keep `HTTPS_PROXY`. If you signed in to a Claude apps gateway, also remove [its entries from your user settings](/docs/en/claude-apps-gateway#set-the-gateway-url-in-user-settings) and run `/logout`, which removes saved MCP server logins and plugin secrets too |
| `it isn't offered yet through a gateway or proxy`, with an [Enterprise Admin Console sign-in](/docs/en/authentication#log-in-to-claude-code) | Run `/status`. If `API provider` shows a provider that the [requirements](#requirements) rule out, such as `Microsoft Foundry` or `Amazon Bedrock (Mantle)`, [turn off Code Mode](#turn-off-code-mode) to stop seeing the line. Otherwise, follow the previous row |
| `it doesn't work with an API key helper` | Remove `apiKeyHelper`, `ANTHROPIC_AUTH_TOKEN`, and any `Authorization` or `X-Api-Key` header in `ANTHROPIC_CUSTOM_HEADERS`. Then sign in or set `ANTHROPIC_API_KEY` |
| `it only works with Opus 5.5, Sonnet 5.5 and later models` | Pass the full name of a [supported model](#requirements) that your account can use, for example `--model claude-opus-5-5`, or on Microsoft Foundry the name of your deployment of one. Avoid aliases such as `sonnet`, which [select older models on some providers](/docs/en/model-config#model-aliases) |
| `it doesn't work in background jobs` | Start in the foreground, without `--remote-control`. If the reason shows in a teammate's split pane, use the [in-process display mode](/docs/en/agent-teams#choose-a-display-mode) to run teammates in Code Mode |
| `it needs settings that Claude Code downloads from Anthropic` | [Update Claude Code](/docs/en/setup#update-claude-code) to meet the [telemetry settings requirement](#requirements). To stay on your version, unset the variable that [turns off feature-flag fetching](/docs/en/env-vars#features-that-need-feature-flag-fetching), such as `DISABLE_TELEMETRY` |
| `OpenTelemetry tracing is on` | To keep [traces](/docs/en/monitoring-usage#traces-beta) on, [update Claude Code](/docs/en/setup#update-claude-code) to meet the [telemetry settings requirement](#requirements). To stay on your version, unset `CLAUDE_CODE_ENHANCED_TELEMETRY_BETA`, `ENABLE_ENHANCED_TELEMETRY_BETA`, and `ENABLE_BETA_TRACING_DETAILED` if you can work without traces |
| `OpenTelemetry is on` | To keep events and metrics on, [update Claude Code](/docs/en/setup#update-claude-code) and meet the [telemetry settings requirement](#requirements). To stay on your version, unset `CLAUDE_CODE_ENABLE_TELEMETRY` and `ENABLE_BETA_TRACING_DETAILED` if you can work without [OpenTelemetry export](/docs/en/monitoring-usage) |
| `it doesn't yet work with the plugin` | [Update Claude Code](/docs/en/setup#update-claude-code) to meet the [mods requirement](#requirements). To stay on your version, run `/plugin` and disable each plugin that the reason names. If your organization turned one on, ask your administrator to turn it off |
| `it doesn't yet work with an installed mod` | [Update Claude Code](/docs/en/setup#update-claude-code) to meet the [mods requirement](#requirements). To stay on your version, run `/plugin` and disable each mod you installed |
| `it can't be used together with agent teams yet` | To keep agent teams on, [update Claude Code](/docs/en/setup#update-claude-code) to v2.1.326 or later. To stay on your version, unset `CLAUDE_CODE_EXPERIMENTAL_AGENT_TEAMS` |
| `this launch's tool options` | Start without `--restricted`, add `REPL` to `--tools`, and remove `REPL` from `--disallowedTools` and your `deny` rules |
| `couldn't read your organization's settings or policy` | Start again. If your Enterprise Admin Console sign-in ended, run `claude auth login` and select your organization. If the reason stays and your network blocks `api.anthropic.com`, ask your administrator to allow that host. If you use a cloud provider and not that sign-in, you can instead unset `ANTHROPIC_API_KEY` and run `claude auth logout`, which also removes saved MCP server logins and plugin secrets |
| `couldn't save your answer` | Make `~/.claude.json` writable |
| `your organization's settings don't allow it` | Ask your administrator about the [managed setting](#block-code-mode-for-your-organization) |
| `it isn't offered yet to organizations under HIPAA` | [Turn off Code Mode](#turn-off-code-mode) to stop seeing the line |

If you see no line about Code Mode, run `claude --version`. If your version is older than v2.1.323, update. Then check that `CLAUDE_CODE_EXPERIMENTAL_CODE_MODE` is `1` in your shell or user settings, and remove any `0` from those and from any `--settings` file.

### Permission prompt with a countdown

In auto mode, if you approve code yourself after [repeated classifier blocks](/docs/en/permission-modes#when-auto-mode-falls-back), you can be asked about tool calls in that code and in earlier code that's still running. You can also be asked about those calls in auto mode when you approved the code because of an [`ask` rule](#approve-each-piece-of-code-first) or a `PreToolUse` hook on `REPL`.

With no IDE connected, the prompt can show a countdown:

```text theme={null}
Claude Code will automatically block this request in 1:59, to avoid holding up an unattended session
```

Answer before the countdown ends. Otherwise that call is refused, and later calls that would show a countdown are refused without a prompt. To see the prompts again, send Claude a message.

Before v2.1.327, you could also be asked about the remaining calls in running code after Claude started new code, even if the classifier allowed the new code. To see fewer of these prompts, [update Claude Code](/docs/en/setup#update-claude-code) to v2.1.327 or later.

### Tool call refused by a hook

If Claude reports a refused call, ask it for the error text. These errors mean your [`PreToolUse` hook](/docs/en/hooks#pretooluse) gave no decision:

* **`the hook did not finish`**: your hook timed out, or your agent hook ended without a decision. Raise the hook's [`timeout`](/docs/en/hooks#common-fields), or set [`"onFailure": "continue"`](#tool-call-ran-after-a-hook-failed) on a `command` or `http` hook. If an agent hook still gives this error, move the check to a `command` hook. After Claude runs code, you can see this error on calls outside code too
* **`the hook failed`**: your hook failed on a call from code, for example because it couldn't start. Find the failure in the [debug log](/docs/en/hooks#debug-hooks) and fix it. You see this error on versions before v2.1.329. On later versions, you can see it after you turn off [feature-flag fetching](/docs/en/env-vars#features-that-need-feature-flag-fetching) during a session

### Tool call ran after a hook failed

To stop a call from code when its `PreToolUse` hook fails, use a `command` or `http` hook and set [`"onFailure": "block"`](/docs/en/hooks#block-the-action-when-a-hook-fails). If several settings files have that hook, give it the same `onFailure` value in each.

On v2.1.329 or later, the call has these outcomes with `command` and `http` hooks:

| `onFailure` | Hook times out | Hook fails another way, such as a missing script |
| :- | :- | :- |
| Not set | Refused | Goes on to permission checks, [with rare exceptions](#tool-call-refused-by-a-hook) |
| `"block"` | Refused | Refused |
| `"continue"` | Goes on to permission checks | Goes on to permission checks |

### Code output withheld by a hook

If you expected output from code and see `UserPromptSubmit operation blocked by hook` in Claude's reply, your [`UserPromptSubmit`](/docs/en/hooks#userpromptsubmit) hook received the output as a prompt and blocked it. If Claude reports only the hook's reason, ask it to quote the message it received.

On v2.1.328 or later, `UserPromptSubmit` hooks don't receive code output. To let the output through on an earlier version, update Claude Code or change the hook:

* **Update**: if you rely on the hook to check code output, first [move the check to a `PostToolUse` hook](#check-code-output-with-a-hook). Then [update Claude Code](/docs/en/setup#update-claude-code) to v2.1.328 or later
* **Stay on your version**: change the hook so that it doesn't block when `source` in its input is `poll_event`

## Related resources

* [Permission modes](/docs/en/permission-modes): compare auto mode with the modes that prompt you
* [Hooks reference](/docs/en/hooks): write `PreToolUse` and `PostToolUse` hooks
* [Managed settings](/docs/en/managed-settings): apply one configuration across an organization