# Commands
Source: https://code.claude.com/docs/en/commands

Reference for commands available in Claude Code, including built-in commands and bundled skills.

Commands control Claude Code from inside a session. They provide a quick way to switch models, manage permissions, clear context, run a workflow, and more.

Type `/` to see the commands available to you, or type `/` followed by letters to filter. [How the command menu matches what you type](#how-the-command-menu-matches-what-you-type) covers highlighting, typos, and the few commands Claude Code hides from the menu until you type their full name.

A command is only recognized at the start of your message. Text that follows the command name becomes its arguments. At the terminal prompt, you can start one message with several [skills](/docs/en/skills#stack-several-skills-in-one-message): typing `/skill-a /skill-b do XYZ` loads both skills and passes the trailing text to each as arguments. Up to six skills can be chained.

If you send a command while Claude is responding, Claude Code queues it and runs it after the current turn finishes. Claude Code runs some commands immediately without interrupting the response, such as `/status`, `/tasks`, and `/usage`. In [fullscreen rendering](/docs/en/fullscreen), Claude Code also opens dialog commands such as `/theme` and `/help` immediately. Before v2.1.234, Claude Code queued those dialogs until the turn finished.

## Commands across a typical workflow

Most commands are useful at a specific point in a session, from setting up a project to shipping a change.

### First session in a repo

In your first session in a repository, run `/init` to generate a starter `CLAUDE.md`, then `/memory` to refine it, unless the repository already has an [`AGENTS.md`](/docs/en/memory#agents-md). Use `/mcp` to set up any servers the project needs, ask Claude to create any [subagents](/docs/en/sub-agents) you want, and run `/permissions` to set your approval rules.

### During a task

Before a large change in your task, run `/plan` to have Claude write a plan. `/model` and `/effort` adjust which model you're using and how much reasoning it applies. When the conversation gets long, `/context` shows what's filling the window and `/compact` summarizes it to free space. Use `/btw` for a side question that shouldn't add to the conversation history.

### Run work in parallel

Claude delegates side tasks to [subagents](/docs/en/sub-agents), and `/tasks` lists the current session's background work, including subagents that have finished. `/background` detaches the whole session to keep running as a [background agent](/docs/en/agent-view) and frees your terminal. For a large change that spans the codebase, `/batch` decomposes it into independent units and runs each in its own [worktree](/docs/en/worktrees). See [Run agents in parallel](/docs/en/agents) for how these approaches relate.

### Before you ship

Before you ship, run `/diff` to see what changed. `/code-review` checks the current diff for correctness bugs and can apply the findings with `--fix`; pass a PR number, such as `/code-review high 1234`, to review a pull request instead. `/review` is an alias. `/code-review ultra` runs a multi-agent review in the cloud. `/security-review` checks the diff for security vulnerabilities.

### Between sessions

To start fresh on a new task while keeping project memory, run `/clear`. `/resume` returns to an earlier conversation, `/branch` branches the current one to try a different direction, and `/fork` copies it into a new [background session](/docs/en/agent-view). `/teleport` pulls a cloud session into this terminal, and `/remote-control` lets you continue this local session from another device.

### When something is wrong

When something goes wrong in a session, `/rewind` rolls code and conversation back to a checkpoint. `/doctor` runs a setup checkup that diagnoses installation and configuration issues and can fix them, `/debug` diagnoses runtime issues, and `/feedback` reports a bug with session context attached.

## All commands

The table below lists all the commands included in Claude Code. Most are built-in commands whose behavior is coded into the CLI. Two kinds of entries are marked:

* **[Skill](/docs/en/skills#bundled-skills)**: a bundled skill. It works like skills you write yourself: a prompt handed to Claude.
* **[Workflow](/docs/en/workflows#bundled-workflows)**: a bundled [dynamic workflow](/docs/en/workflows) that fans work out across many subagents and runs in the background.

To add your own commands, see [skills](/docs/en/skills).

In the table below, `<arg>` indicates a required argument and `[arg]` indicates an optional one.

> [!NOTE]
>
> Not every command appears for every user. Availability depends on your platform, plan, and environment. For example, `/upgrade` doesn't show on Enterprise plans.

| Command | Purpose |
| :- | :- |
| `/access` | Open a read-only list of the verification programs your account is in, such as the [Cyber Verification Program](https://support.claude.com/en/articles/14604842-cyber-verification-program). Requires a Claude subscription and Claude Code v2.1.334 or later |
| `/add-dir <path>` | Add a working directory for file access. Type a partial path to see matching directory suggestions; press `Tab` to accept one. Most `.claude/` configuration [isn't discovered](/docs/en/permissions#additional-directories-grant-file-access-not-configuration) from the added directory. You can't add most [network paths](/docs/en/errors#working-directory-is-a-network-path), such as `\\server\share`. After a successful add, your [`DirectoryAdded` hooks](/docs/en/hooks#directoryadded) run. If you run `/add-dir` while Claude is responding, Claude's next tool call can access the directory once you confirm the add |
| `/advisor [model\|off]` | The advisor is deprecated and turns off starting in January 2027. Enable or disable the [advisor tool](/docs/en/advisor), which consults a second model for guidance at key moments during a task. Accepts `fable`, `opus`, `sonnet`, or a full model ID. `fable` requires [Fable access](/docs/en/advisor#choose-an-advisor-model) |
| `/agents` | Print a reminder to ask Claude to create or manage [subagents](/docs/en/sub-agents), or to edit `.claude/agents/` or `~/.claude/agents/` directly. On v2.1.197 and earlier, opens an interactive interface for creating and managing subagent configurations |
| `/artifact-capabilities` | **[Skill](/docs/en/skills#bundled-skills).** Load the reference for the runtime capabilities a published [artifact](/docs/en/artifacts) can use, such as [calling your connectors](/docs/en/artifacts#pull-live-data-with-mcp-connectors) or [offering a file download](/docs/en/artifacts#offer-a-file-download), including which ones your account has. Offered in some sessions that have [artifacts](/docs/en/artifacts#availability) |
| `/artifact-diagramming` | **[Skill](/docs/en/skills#bundled-skills).** Load diagramming guidance for Claude to follow in [artifacts](/docs/en/artifacts): when a diagram helps, what to draw, and how to write inline SVG that stays legible in light and dark themes. Offered in some sessions that have [artifacts](/docs/en/artifacts#availability). Requires Claude Code v2.1.221 or later |
| `/artifacts` | List the [artifacts](/docs/en/artifacts#find-an-artifact-again) you own or that are shared with you, then attach one to the session, open it in your browser, or copy its link. Available where [artifacts](/docs/en/artifacts#availability) are |
| `/auto-mode-setup` | [Draft `autoMode.environment` entries](/docs/en/auto-mode-config#generate-environment-entries) from your project and recent sessions, then review the draft and save it to your user settings. On a Pro, Max, Ultra, or Team plan, requires Claude Code v2.1.228 or later, or v2.1.233 or later on native Windows. On an Enterprise plan or with a Claude Console API key, requires v2.1.283 or later. If the command is missing, see [`/auto-mode-setup` returns "Unknown command"](/docs/en/auto-mode-config#auto-mode-setup-returns-unknown-command) |
| `/autocompact [auto\|<tokens>]` | Set the auto-compact window: how full the context window gets before Claude Code compacts automatically. Pass a size such as `500k`, or `auto` to return to the window tuned for your model. Claude Code saves the value to user settings and applies it to the current session. See [Set the auto-compact window](/docs/en/model-config#set-the-auto-compact-window) for accepted values and what overrides it. Without an argument, opens a dialog that shows the current window. Requires Claude Code v2.1.221 or later |
| `/autofix-pr [prompt]` | Spawn a [cloud session](/docs/en/claude-code-on-the-web#auto-fix-pull-requests) that watches the current branch's PR and pushes fixes when CI fails or reviewers leave comments. Detects the open PR from your checked-out branch with `gh pr view`; to watch a different PR, check out its branch first. By default the cloud session is told to fix every CI failure and review comment; pass a prompt to give it different instructions, for example `/autofix-pr only fix lint and type errors`. Requires the `gh` CLI and access to [cloud sessions](/docs/en/claude-code-on-the-web) |
| `/background [prompt]` | Detach the current session to run as a [background agent](/docs/en/agent-view) and free this terminal. Pass a prompt to send one more instruction before detaching. Monitor the session with `claude agents`. To copy the conversation into a new background session while this one keeps running, use `/fork`. While a `/ship` or `/steward` watch is on, see [Messages during a watch](/docs/en/ship-command-troubleshooting#messages-during-a-watch). Alias: `/bg` |
| `/batch <instruction>` | **[Skill](/docs/en/skills#bundled-skills).** Orchestrate large-scale changes across a codebase in parallel. Researches the codebase, decomposes the work into 5 to 30 independent units, and presents a plan. Once approved, spawns one [background subagent](/docs/en/sub-agents#run-subagents-in-foreground-or-background) per unit in an isolated [worktree](/docs/en/worktrees). Each subagent implements its unit, runs tests, and opens a PR or reports what happened. Requires a git repository or a [`WorktreeCreate` hook](/docs/en/worktrees#non-git-version-control) that creates the worktrees. Outside a git repository, `/batch` requires Claude Code v2.1.281 or later. Example: `/batch migrate src/ from JavaScript to TypeScript` |
| `/big-bets [area or idea]` | Start a cloud session to find the [work that could make or save you the most money](/docs/en/claude-code-on-the-web#big-bets). Rolling out gradually, so check whether your `/` menu lists it. Requires Claude Code v2.1.354 or later |
| `/branch [name]` | Create a branch of the current conversation at this point, so you can try a different direction without losing the conversation as it stands. Switches you into the branch and preserves the original, which you can return to with `/resume`. To run a copy as a separate [background session](/docs/en/agent-view) instead of switching into it, use `/fork`; to hand a side task to a [subagent](/docs/en/sub-agents) that reports back into this conversation, use `/subtask` |
| `/btw [question]` | Ask a [side question](/docs/en/interactive-mode#side-questions-with-%2Fbtw) about the current session without adding to the conversation |
| `/buddy` | Removed. Through January 3, 2027 UTC, hatched a virtual pet that sat beside the message box |
| `/bug [report]` | Report a bug or share your conversation. You choose how much session history to include and confirm on a consent screen before anything is sent. When you're signed in to Anthropic on a first-party connection, the report goes to Anthropic; on a third-party provider, or without Anthropic credentials, Claude Code writes the report to a [local archive under `~/.claude/feedback-bundles/`](/docs/en/data-usage#telemetry-services) that you forward yourself. In the [VS Code extension](/docs/en/vs-code#use-the-prompt-box), `/bug` opens the extension's own feedback dialog instead; requires Claude Code v2.1.229 or later. When you run it while Claude is responding, Claude Code opens the dialog immediately. Before v2.1.232, Claude Code queued the command until the turn finished. Alias: `/share`. Before v2.1.212, `/bug` and `/share` were aliases of `/feedback` |
| `/cd <path>` | Move this session to a new working directory, keeping the conversation. Type a partial path to see matching directory suggestions; press `Tab` to accept one. For what Claude Code applies from the new directory as soon as you move, and how `/cd` differs from `/add-dir`, see [Move the session to another directory](/docs/en/permissions#move-the-session-to-another-directory) |
| `/changelog` | Browse and search the release notes for each version. Requires Claude Code v2.1.345 or later. Alias: `/release-notes` |
| `/chrome` | Configure [Claude in Chrome](/docs/en/chrome) settings |
| `/claude-api [migrate\|upgrade\|api-version\|managed-agents-onboard\|managed-agents-secure\|prompt-audit\|harness-audit\|cost-optimize\|latency-optimize\|build-eval\|hillclimb\|preserved-thinking-migration]` | **[Skill](/docs/en/skills#bundled-skills).** Load [Claude API](https://platform.claude.com/docs/en/api/overview) and [Managed Agents](https://platform.claude.com/docs/en/managed-agents/overview) reference material for your project's language. For what each subcommand does and the version it requires, see [Work on Claude API projects](/docs/en/skills#work-on-claude-api-projects) |
| `/claude-approvals [what to change or explain]` | **[Skill](/docs/en/skills#bundled-skills).** Edit, explain, or tune a [Claude Approvals](/docs/en/approvals) policy file or classifier. Requires Claude Code v2.1.331 or later and [feature-flag fetching](/docs/en/env-vars#features-that-need-feature-flag-fetching) |
| `/claude-in-chrome [task]` | **[Skill](/docs/en/skills#bundled-skills).** Have Claude carry out a task in your browser, such as testing a page, filling a form, or reading console logs, through [Claude in Chrome](/docs/en/chrome). Available when Chrome integration is enabled for the session, for example with `claude --chrome`, or when Claude Code can offer to [install the extension](/docs/en/chrome#install-the-extension-when-claude-asks) |
| `/clear [name]` | Start a new conversation with empty context. Pass a name to label the previous conversation in the `/resume` picker. To free up context while continuing the same conversation, use `/compact` instead. Resume the previous conversation with `/resume`, or, in the same Claude Code process, restore it from [the rewind menu's previous-session entry](/docs/en/checkpointing#rewind-past-a-cleared-conversation). Aliases: `/reset`, `/new` |
| `/code-review [low\|medium\|high\|xhigh\|max\|ultra] [--fix] [--comment] [--include-nits] [--include-pre-existing] [--max-findings n\|all\|default] [pr#\|branch\|path]` | **[Skill](/docs/en/skills#bundled-skills).** Review the current diff, or a PR number, branch, or path you pass, for correctness bugs. Pass `--fix` to have Claude apply the findings, `--comment` to post them on the GitHub PR or GitLab merge request, or `ultra` to run a deep [cloud review](/docs/en/ultrareview). See [Review locally with `/code-review`](/docs/en/code-review-local) for the effort levels, the `--post` flag, version requirements, targeting, and how it relates to `/simplify`. Alias: `/review` |
| `/color [color\|default]` | Set the prompt bar color for the current session. Available colors: `red`, `blue`, `green`, `yellow`, `purple`, `orange`, `pink`, `cyan`. Use `default` to reset, or run with no argument to pick a random color. When [Remote Control](/docs/en/remote-control) is connected, the color syncs to claude.ai/code. Also available in non-interactive mode (`-p`) |
| `/compact [instructions]` | Free up context by summarizing the conversation so far. Optionally pass focus instructions for the summary. See [how compaction handles rules, skills, and memory files](/docs/en/context-window#what-survives-compaction) |
| `/config [key=value ...]` | Open the [Settings](/docs/en/settings) interface to adjust preferences. Pass `key=value` pairs to set a setting directly, for example `/config verbose=true`, `/config theme=dark`, or `/config model=sonnet`. That form also works in non-interactive mode (`-p`) and from the Claude mobile app via [Remote Control](/docs/en/remote-control). It can't turn on a setting that needs your confirmation in the panel, such as [`autoContinueAtUsageLimit`](/docs/en/interactive-mode#turn-automatic-continue-off). Run `/config --help` to list the keys it accepts. Alias: `/settings` |
| `/context [all]` | Visualize current context usage as a colored grid. Shows optimization suggestions for context-heavy tools, memory bloat, and capacity warnings. When the conversation exceeds the context window, the output includes a [warning](/docs/en/errors#context-exceeds-the-token-limit) showing how far over the limit you are and which command frees space. In [fullscreen mode](/docs/en/fullscreen), `/context` collapses the per-item breakdown to keep the grid visible. Pass `all` to expand it |
| `/copy [N]` | Copy the last assistant response to clipboard. Pass a number `N` to copy the Nth-latest response: `/copy 2` copies the second-to-last. When code blocks or blockquotes are present, shows an interactive picker to select individual blocks or the full response. Press `w` in the picker to write the selection to a file instead of the clipboard, which is useful over SSH |
| `/cost` | Alias for `/usage` |
| `/dataviz [request]` | **[Skill](/docs/en/skills#bundled-skills).** Design guidance for charts, graphs, and dashboards. Claude picks the chart form for the data, assigns color by role, validates the palette for colorblind safety and contrast with a bundled script, and applies mark, interaction, and accessibility rules. Uses a brand-neutral placeholder palette that you replace with your own |
| `/debug [description]` | **[Skill](/docs/en/skills#bundled-skills).** Enable debug logging for the current session and troubleshoot issues by reading the session debug log. Debug logging is off by default unless you started with `claude --debug`, so running `/debug` mid-session starts capturing logs from that point forward. Optionally describe the issue to focus the analysis |
| `/deep-research <question>` | **[Workflow](/docs/en/workflows#bundled-workflows).** Fan out web searches on a question, fetch and cross-check sources, and synthesize a cited report |
| `/design [brief]` | **[Skill](/docs/en/skills#bundled-skills).** Draft UI mockups, screen flows, landing pages, or posters as artboards on one canvas, published as a Claude Design [artifact](/docs/en/artifacts#draft-a-design-canvas), for example `/design a settings screen for a mobile banking app`. Requires Claude Code v2.1.265 or later, a session where [artifacts are available](/docs/en/artifacts#availability), and an account where the [Design template is available](/docs/en/artifacts#start-from-a-slides-design-or-docs-template). Claude Desktop on a [third-party provider](/docs/en/third-party-integrations) has [separate requirements](https://claude.com/docs/third-party/claude-desktop/design-and-slides) |
| `/design consent`, `/design revoke`, `/design-login` | Removed in v2.1.349, because standalone Claude Design at claude.ai/design has closed. [`/design-sync`](/docs/en/artifacts#move-a-design-system-from-standalone-claude-design) no longer needs them. On earlier versions, run `/design-login` if `/design-sync` asks for it |
| `/design-sync [hint]` | **[Skill](/docs/en/skills#bundled-skills).** Publish your repo's React design system to claude.ai as a [Design System artifact](/docs/en/artifacts#sync-a-design-system-from-your-repository). Optionally name the design system, for example `/design-sync Acme DS`. Publishing an artifact requires Claude Code v2.1.329 or later and a session that [meets the requirements](/docs/en/artifacts#design-sync-requirements). Otherwise, the sync stops. The command is unavailable on [third-party providers](/docs/en/third-party-integrations) and through a [Claude apps gateway](/docs/en/claude-apps-gateway#availability-and-limitations) |
| `/desktop` | Continue the current session in the Claude Code Desktop app. See the [`/desktop` requirements](/docs/en/desktop#coming-from-the-cli) for supported platforms, sign-ins, and their minimum versions. Alias: `/app` |
| `/diff` | Review the changes in your working tree, including the edits Claude has made so far. See [Review changes with /diff](/docs/en/interactive-mode#review-changes-with-%2Fdiff) |
| `/doctor [prompt-audit [path]]` | **[Skill](/docs/en/skills#bundled-skills).** Run a setup checkup that diagnoses installation, settings, extension, and `CLAUDE.md` problems and proposes fixes that Claude applies after you confirm. For what the checkup covers, or to audit your instructions with `prompt-audit` instead, see [Check your setup with `/doctor`](/docs/en/skills#check-your-setup-with-/doctor). The `prompt-audit` subcommand requires Claude Code v2.1.283 or later. Alias: `/checkup` |
| `/effort [level\|auto\|status\|ultracode [on\|off]]` | Set the [effort level](/docs/en/model-config#adjust-effort-level): `low` to `xhigh`, `max`, or `auto`; `status` prints it. `ultracode` or `ultracode on` turns [ultracode](/docs/en/workflows#let-claude-decide-with-ultracode) on for the session, and `ultracode off` turns it off; the [`ultracode`](/docs/en/settings-reference#ultracode) key persists. `max` is session-only. The `on` and `off` arguments require Claude Code v2.1.284 or later. If you run `/effort` while Claude is working, see [when the new level starts](/docs/en/model-config#when-a-new-effort-level-starts). Works in `-p` on v2.1.205 or later |
| `/eval-builder [question]` | **[Skill](/docs/en/skills#bundled-skills).** [Test `/code-review`](/docs/en/eval-builder) on your repository's past bugs and tune `REVIEW.md` from the results, or [test a Claude Approvals custom classifier](/docs/en/eval-builder#test-a-claude-approvals-classifier). Requires a Claude subscription sign-in, Claude Code v2.1.346 or later, and [feature-flag fetching](/docs/en/env-vars#features-that-need-feature-flag-fetching) |
| `/exit` | Exit the CLI. In an attached [background session](/docs/en/agent-view#attach-to-a-session), this detaches and the session keeps running. Alias: `/quit` |
| `/export [filename]` | Export the current conversation as plain text. With a filename, writes directly to that file, and on v2.1.327 or later refuses one that already exists. Without, opens a dialog to copy to clipboard or save to a file |
| `/fast [on\|off]` | Toggle [fast mode](/docs/en/fast-mode) on or off, including [while Claude is working](/docs/en/fast-mode#toggle-fast-mode-while-claude-is-working). Availability in non-interactive mode with `-p` is limited; see [Toggle fast mode](/docs/en/fast-mode#toggle-fast-mode) |
| `/feedback [report]` | Send product feedback about Claude Code. Opens the same dialog as [`/bug`](#all-commands), with the same consent step, sending rules, and mid-turn behavior. For feedback drafts that Claude saved earlier, see [SendFeedback tool behavior](/docs/en/tools-reference#sendfeedback-tool-behavior) |
| `/fewer-permission-prompts` | **[Skill](/docs/en/skills#bundled-skills).** Scan your transcripts for common read-only Bash and MCP tool calls, then add a prioritized allowlist to project `.claude/settings.json` to reduce permission prompts |
| `/focus` | Toggle the focus view, which shows only your last prompt, a one-line tool-call summary with edit diffstats, and the final response. In the terminal, `/focus` requires [fullscreen rendering](/docs/en/fullscreen) and stays in effect across sessions; set [`viewMode`](/docs/en/settings-reference#viewmode) in settings to override it. From a Remote Control client, `/focus` [lasts for the current session only](/docs/en/remote-control#limitations) and requires Claude Code v2.1.281 or later |
| `/fork [prompt]` | [Copy the current conversation](/docs/en/agent-view#copy-the-session-with-%2Ffork) into a new background session and keep working here. Pass a prompt and the copy starts working on it immediately; without one it waits in agent view for its first prompt. Except when the copy [edits in place](/docs/en/agent-view#how-file-edits-are-isolated), Claude Code instructs it to create a worktree of its own before making code changes; the isolation instruction requires Claude Code v2.1.221 or later. To hand a side task to a subagent whose result comes back into this conversation, use `/subtask`; to switch into a copy yourself, use `/branch`. When [agent view is turned off](/docs/en/agent-view#turn-off-agent-view), `/fork` starts a [forked subagent](/docs/en/sub-agents#fork-the-current-conversation) instead |
| `/goal [condition\|clear]` | Set a [goal](/docs/en/goal): Claude keeps working across turns until the condition is met or the goal [clears for another reason](/docs/en/goal#how-evaluation-works). With no argument, shows the current or most recently met goal. `clear`, `stop`, `off`, `reset`, `none`, or `cancel` removes an active goal early |
| `/heapdump [--with-text]` | Write a JavaScript heap snapshot and a memory breakdown to `~/Desktop`, or your home directory if that folder doesn't exist, for diagnosing high memory usage. Attach only the `-diagnostics.json` file when reporting a memory issue; the `.heapsnapshot` can contain your full conversation and credentials, so don't share it. [Hidden from the command menu](#how-the-command-menu-matches-what-you-type); type it in full. See [what to do with the output and when to add `--with-text`](/docs/en/troubleshooting#capture-a-heap-snapshot) |
| `/help` | Show help and available commands |
| `/hooks` | View [hook](/docs/en/hooks#the-%2Fhooks-menu) configurations |
| `/ide` | Manage IDE integrations and show status |
| `/import [codex\|gemini\|cursor] [--dry-run] [--yes]` | Bring configuration from OpenAI Codex, Google Gemini CLI, or Cursor on your machine into Claude Code, including instruction files, MCP servers, commands, subagents, and skills. In [non-interactive mode](/docs/en/headless) with `-p`, `/import` lists what it found and gives you the command that confirms the import. Add `--dry-run` to preview without writing anything, or `--yes` to skip the interactive picker. Not available on Amazon Bedrock, Google Cloud's Agent Platform, Microsoft Foundry, or Claude Platform on AWS, or through a [Claude apps gateway](/docs/en/claude-apps-gateway#availability-and-limitations). Also unavailable when you turn off [feature-flag fetching](/docs/en/env-vars#features-that-need-feature-flag-fetching). Importing from Cursor requires v2.1.265 or later |
| `/init` | Initialize project with a `CLAUDE.md` guide. Set `CLAUDE_CODE_NEW_INIT=1` for an interactive flow that also walks through skills, hooks, and personal memory files. If `/init` finds OpenAI Codex or Google Gemini CLI configuration, it offers to carry it over with `/import` |
| `/insights` | Generate an HTML report analyzing your recent sessions on this machine: which projects you work in, how you use Claude Code, where things go wrong, and features to try. Not available in [cloud sessions](/docs/en/claude-code-on-the-web). See [Analyze your usage patterns](/docs/en/costs#analyze-your-usage-patterns) for the report location, retention, and cost |
| `/install-github-app` | Install the Claude GitHub App for a repository, with an optional step to set up [GitHub Actions](/docs/en/github-actions) workflows and secrets. Walks you through selecting a repo and configuring the integration. Works only with github.com repositories. When your repository's git remote is on gitlab.com or bitbucket.org, the command prints a notice and exits instead of starting setup. To run Claude Code from GitLab pipelines, see [GitLab CI/CD](/docs/en/gitlab-ci-cd) |
| `/install-slack-app` | Install the Claude Slack app. Opens a browser to complete the OAuth flow |
| `/keybindings` | Open your [keyboard shortcuts](/docs/en/keybindings) file |
| `/list-agents` | List the subagents, [agent team](/docs/en/agent-teams) teammates, and other Claude Code sessions Claude can message, with the name to use for each. See [cross-session messaging](/docs/en/cross-session-messaging). Also available as `/peers`. Teammate rows and the first line showing this session's own name require v2.1.239 or later. Available only in sessions where [cross-session messaging is enabled](/docs/en/cross-session-messaging#availability) |
| `/login` | Sign in to your Anthropic account |
| `/logout` | Sign out from your Anthropic account |
| `/loop [interval] [prompt]` | **[Skill](/docs/en/skills#bundled-skills).** Run a prompt repeatedly while the session stays open. Omit the interval and Claude [self-paces between iterations](/docs/en/scheduled-tasks#let-claude-choose-the-interval). Omit the prompt and Claude runs the [built-in maintenance prompt](/docs/en/scheduled-tasks#run-the-built-in-maintenance-prompt) or your [`loop.md`](/docs/en/scheduled-tasks#customize-the-default-prompt-with-loop-md). Example: `/loop 5m check if the deploy finished`. See [Run prompts on a schedule](/docs/en/scheduled-tasks). Alias: `/proactive` |
| `/mcp [(reconnect\|enable\|disable) (<server>\|all)]` | Manage MCP server connections and OAuth authentication. Run with no argument to open the interactive list, or pass `reconnect`, `enable`, or `disable` with a server name or `all` to change connection state without opening it. `reconnect all` [retries every server that failed or needs authentication](/docs/en/mcp#retry-failed-servers-yourself). In non-interactive mode (`-p`), `/mcp` with no argument prints a text summary of server status |
| `/memory` | Edit `CLAUDE.md` files, enable or disable [auto memory](/docs/en/memory#auto-memory), and view auto memory entries |
| `/mobile` | Show QR code to download the Claude mobile app. Aliases: `/ios`, `/android` |
| `/model [model]` | Switch the AI model and save it as your default for new sessions. For models that support it, use left/right arrows to [adjust effort level](/docs/en/model-config#adjust-effort-level). With no argument, opens a picker; press `s` on a row to switch for the current session only. See [when the new model starts](/docs/en/interactive-mode#when-claude-code-sends-what-you-queued). Before v2.1.242, it could wait. With `-p`, pass a model argument, which isn't saved as your default; requires v2.1.205 or later |
| `/motion [brief]` | **[Skill](/docs/en/skills#bundled-skills).** Make a new animation from your brief as a [Claude Motion](https://support.claude.com/en/articles/17454997-get-started-with-claude-motion) artifact, for example `/motion an explainer of how our deploy pipeline works`. Available in local sessions in the [Desktop app](/docs/en/desktop) and in Anthropic-hosted [cloud sessions](/docs/en/claude-code-on-the-web), not in the terminal or IDE extensions. Requires Claude Code v2.1.323 or later and a Team or Enterprise account where the [Motion template is available](/docs/en/artifacts#start-from-a-slides-design-or-docs-template) |
| `/notifications` | List this session's notifications, such as an expiring login or an MCP server that needs sign-in. Rolling out gradually, so check whether your `/` menu lists it. Requires Claude Code v2.1.348 or later |
| `/output-style [style]` | List [output styles](/docs/en/output-styles) or switch to one, for example `/output-style concise`. See [Change your output style](/docs/en/output-styles#change-your-output-style). Requires Claude Code v2.1.269 or later |
| `/passes` | Share a free week of Claude Code with friends. Only visible if your account is eligible |
| `/permissions` | Manage allow, ask, and deny rules for tool permissions. Opens an interactive dialog where you can view rules by scope, add or remove rules, manage working directories, and review [recent auto mode denials](/docs/en/auto-mode-config#review-denials). You can also view and edit [auto mode classifier rules](/docs/en/auto-mode-config#edit-rules-from-permissions) from the dialog's **Auto mode** tab. In the desktop app, edit your [settings files](/docs/en/auto-mode-config#where-the-classifier-reads-configuration) instead. Alias: `/allowed-tools` |
| `/plan [open\|description]` | Have Claude write a plan before it starts the work, in [plan mode](/docs/en/permission-modes#analyze-before-you-edit-with-plan-mode) or [a sidebar](/docs/en/permission-modes#plan-in-a-sidebar). Pass an optional description to start with that task, for example `/plan fix the auth bug`. To open the session's plan in the sidebar or your editor, run `/plan open` in a local terminal session. When `/plan open` uses your editor, Claude Code also turns on plan mode |
| `/plugin [subcommand]` | Manage Claude Code [plugins](/docs/en/plugins/overview). Run with no argument to open the plugin menu, or pass a subcommand such as `list`, `install`, `enable`, or `disable` to act directly. Claude Code can activate a plugin during the install; the [install summary](/docs/en/plugins/install#install-a-plugin) tells you whether it did or whether to run `/reload-plugins` |
| `/plugin-authoring` | Load the reference Claude works from to [write a mod](/docs/en/plugins/mods/create#ask-claude-for-a-mod). Claude can load it on its own when you ask for a mod. This is a skill from a [built-in plugin](/docs/en/plugins/mods/overview#mods-built-into-claude-code), which you can turn off in `/plugin`. Requires Claude Code v2.1.287 or later |
| `/powerup` | Discover Claude Code features through quick interactive lessons with animated demos |
| `/pr-comments [PR]` | Removed in v2.1.91. Ask Claude directly to view pull request comments instead. On earlier versions, fetches and displays comments from a GitHub pull request; automatically detects the PR for the current branch, or pass a PR URL or number. Requires the `gh` CLI |
| `/privacy-settings` | View and update your privacy settings or get a link to them on claude.ai. Only available for Pro, Max, and Ultra plan subscribers |
| `/project [id\|address\|clear] [--save]` | Set the claude.ai Project for this session's usage reports. Requires Claude Code v2.1.345 or later and [feature-flag fetching](/docs/en/env-vars#features-that-need-feature-flag-fetching). Available on Enterprise plans, depending on your organization's [data and compliance setup](https://support.claude.com/en/articles/18251257-track-spend-by-cost-code-with-project-tags). See [Set the claude.ai Project for a session](/docs/en/settings-reference#set-the-claude-ai-project-for-a-session) |
| `/radio` | Open Claude FM lo-fi radio in your browser. Prints the stream URL when no browser is available |
| `/rate-limit-options` | Show ways to keep working when a claude.ai usage limit blocks a request: wait and [continue automatically when the limit resets](/docs/en/interactive-mode#wait-for-a-usage-limit-to-reset), add [usage credits](/docs/en/costs#add-usage-credits-to-your-subscription), or upgrade your plan. Claude Code can also open this menu on its own when you hit a limit at your own terminal. See [Turn automatic continue off](/docs/en/interactive-mode#turn-automatic-continue-off). Requires a claude.ai subscription. The wait-and-continue rows require Claude Code v2.1.234 or later |
| `/recap` | Generate a one-line summary of the current session on demand. See [Session recap](/docs/en/interactive-mode#session-recap) for the automatic recap that appears after you've been away |
| `/reload-plugins [--force]` | Reload all active [plugins](/docs/en/plugins/overview) to apply pending changes without restarting. Reports counts for each reloaded component and flags any load errors. When the reload would change which MCP tools are loaded and invalidate the prompt cache, the command warns and skips unless you pass `--force`. Also available in non-interactive mode (`-p`), the Agent SDK, and the desktop app, where it runs only on input typed directly into the session and doesn't apply plugin MCP server changes; requires Claude Code v2.1.260 or later. See [Apply plugin changes without restarting](/docs/en/plugins/cli-reference#reload-plugins) |
| `/reload-skills` | Re-scan [skill](/docs/en/skills) and command directories so skills added or changed on disk during the session become available without restarting. Reports how many skills are available and how many were added or removed |
| `/remote-control` | Make this session available for [Remote Control](/docs/en/remote-control) from claude.ai. Running it while signed out prints that Remote Control requires a claude.ai subscription and tells you how to sign in. Alias: `/rc` |
| `/remote-env` | Choose the default [cloud environment](/docs/en/cloud-environments#select-an-environment-from-the-cli) for cloud sessions you start from the CLI |
| `/rename [name]` | Rename the current session and show the name on the prompt bar. Without a name, auto-generates one from conversation history. Also available in non-interactive mode (`-p`). Claude Code caps the name at 200 characters and replaces its control characters and most invisible characters with spaces. If that leaves the name empty, you see `That name is empty once invisible characters are removed. Usage: /rename <name>` |
| `/restart` | Restart Claude Code and resume this session, which applies an installed update. Run it when the footer offers it after an update installs. Requires a Pro, Max, or Ultra plan and a native install on macOS or Linux, not WSL. Requires Claude Code v2.1.288 or later. Alias: `/update` |
| `/resume [session]` | Resume a conversation by ID or name, or open the session picker. [Background sessions](/docs/en/agent-view) appear in the picker marked with `bg`. Resuming one that is still running, from the picker or by ID or name, [opens that session](/docs/en/sessions#resume-a-running-background-session): your current conversation moves to the background and this terminal attaches to the running one. Press `←` on an empty prompt to return to agent view, which also lists the conversation you left. Before v2.1.285, Claude Code refused and told you to open the session with `claude attach` or stop it first. Alias: `/continue` |
| `/review [low\|medium\|high\|xhigh\|max\|ultra] [--fix] [--comment] [--include-nits] [--include-pre-existing] [--max-findings n\|all\|default] [pr#\|branch\|path]` | Alias of [`/code-review`](/docs/en/code-review-local): reviews the current diff, or a PR number, branch, or path you pass, such as `/review 1234`, and takes the same effort levels and flags. For a deep cloud review, use [`/code-review ultra`](/docs/en/ultrareview) |
| `/rewind` | Rewind the conversation and/or code to a previous point, or summarize from a selected message. See [checkpointing](/docs/en/checkpointing). Aliases: `/checkpoint`, `/undo` |
| `/run` | **[Skill](/docs/en/skills#bundled-skills).** Launch and drive your project's app to see a change working, not only passing tests. See [Run and verify your app](/docs/en/skills#run-and-verify-your-app) |
| `/run-skill-generator` | **[Skill](/docs/en/skills#bundled-skills).** Teach `/run` and `/verify` how to build, launch, and drive your project's app from a clean environment by writing a per-project [skill](/docs/en/skills#run-and-verify-your-app) |
| `/sandbox` | Toggle [sandbox mode](/docs/en/sandboxing). Available on supported platforms only |
| `/schedule [description]` | Create, update, list, or run [cloud scheduled tasks](/docs/en/routines), formerly routines. Claude walks you through the setup conversationally. You can also ask about a [scheduled task's recent runs](/docs/en/routines#manage-scheduled-tasks-from-the-cli). Alias: `/routines` |
| `/scroll-speed` | Adjust mouse wheel [scroll speed](/docs/en/fullscreen#mouse-wheel-scrolling) interactively. Available in [fullscreen rendering](/docs/en/fullscreen) only and not in the JetBrains IDE terminal |
| `/security-review` | Analyze the changes on your current branch for security vulnerabilities. Reviews the diff between your branch and origin's default branch, identifying risks like injection, auth issues, and data exposure. Needs an `origin` remote; if the review fails with an `ambiguous argument` error, see the [error reference](/docs/en/errors#security-review-fails-without-origin-head) |
| `/setup-bedrock` | Configure [Amazon Bedrock](/docs/en/amazon-bedrock) authentication, region, and model pins through an interactive wizard. [Hidden from the command menu](#how-the-command-menu-matches-what-you-type) until `CLAUDE_CODE_USE_BEDROCK=1` is set; type it in full. First-time Amazon Bedrock users can also access this wizard from the login screen |
| `/setup-vertex` | Configure [Google Cloud's Agent Platform](/docs/en/google-vertex-ai) authentication, project, region, and model pins through an interactive wizard. [Hidden from the command menu](#how-the-command-menu-matches-what-you-type) until `CLAUDE_CODE_USE_VERTEX=1` is set; type it in full. First-time Google Cloud's Agent Platform users can also access this wizard from the login screen |
| `/ship [level] [pr] [+bot]` | **[Skill](/docs/en/skills#bundled-skills).** Commit and push your work [where `/ship` can](/docs/en/ship-command#what-%2Fship-commits-and-pushes), open a GitHub, [GitLab, Bitbucket, or Azure DevOps](/docs/en/ship-command#set-up-%2Fship-and-%2Fsteward) pull request if your branch has none, then review the change. Claude then watches the pull request in this session and pushes fixes for review feedback and failing checks. `/ship stop` ends the watch. See [Get a pull request ready with `/ship`](/docs/en/ship-command). If the command is missing, see [Troubleshooting](/docs/en/ship-command-troubleshooting) |
| `/ship:review` | Alias for [`/code-review`](/docs/en/code-review-local) |
| `/simplify [target]` | **[Skill](/docs/en/skills#bundled-skills).** Review the changed code for cleanup opportunities and apply the fixes. Four review [agents](/docs/en/sub-agents) run in parallel, covering reuse of existing helpers, simplification, efficiency, and whether the change is at the right level of abstraction. The review doesn't look for correctness bugs. Use `/code-review` to find bugs. Pass a path or PR reference to review a specific target |
| `/skill-doctor` | Show what each of your [skills](/docs/en/skills) costs in context and how often it gets used, so you can [find skills to turn off](/docs/en/skills#find-unused-skills). Requires Claude Code v2.1.252 or later and [feature-flag fetching](/docs/en/env-vars#features-that-need-feature-flag-fetching) |
| `/skills` | List available [skills](/docs/en/skills). Type to filter the list by name, description, or source. Press `t` to sort by token count, `Space` or `Enter` to [cycle a skill's visibility to Claude and the `/` menu](/docs/en/skills#override-skill-visibility-from-settings), and `Esc` to save and close. You can't cycle plugin skills, skills whose frontmatter sets `disable-model-invocation: true`, or skills with a `skillOverrides` entry in managed settings or the `--settings` flag |
| `/slides [brief]` | **[Skill](/docs/en/skills#bundled-skills).** Make a new presentation as a [Claude Slides](https://support.claude.com/en/articles/17153992-what-are-artifacts-and-how-do-i-use-them#h_11d5a9a5fa) artifact filled from your brief, for example `/slides a quarterly review of the platform team`. Requires Claude Code v2.1.265 or later, a session where [artifacts are available](/docs/en/artifacts#availability), and an account where the [Slides template is available](/docs/en/artifacts#start-from-a-slides-design-or-docs-template); otherwise the command doesn't appear. Claude Desktop on a [third-party provider](/docs/en/third-party-integrations) has [separate requirements](https://claude.com/docs/third-party/claude-desktop/design-and-slides) |
| `/stats` | Alias for `/usage`. Opens on the Stats tab |
| `/status` | Open the Settings interface on the Status tab, showing version, model, account, and connectivity. A `Session kind` row reads `background job · attached` or `background job · unattended` in a [background session](/docs/en/agent-view), depending on whether a terminal is attached, and `interactive` in any other session. Works while Claude is responding |
| `/statusline` | Configure Claude Code's [status line](/docs/en/statusline). Describe what you want, or run without arguments to auto-configure from your shell prompt |
| `/steward [pr] [+bot]` | **[Skill](/docs/en/skills#bundled-skills).** Watch your open pull request on GitHub, GitLab, Bitbucket, or Azure DevOps in this session and push fixes for review feedback and failing checks. Skips the review that [`/ship`](/docs/en/ship-command) runs first. `/steward stop` ends the watch. See [Watch without a review using `/steward`](/docs/en/ship-command#start-a-watch-with-%2Fsteward). If the command is missing, see [Troubleshooting](/docs/en/ship-command-troubleshooting). Alias: `/ship:steward` |
| `/stickers` | Check Claude Code sticker availability |
| `/stop` | Stop the [background session](/docs/en/agent-view) you're attached to, or the one you send it to as a [peek reply](/docs/en/agent-view#peek-and-reply); the transcript and any worktree are kept. To detach without stopping, use `/exit` or press `←` |
| `/subtask <task>` | Spawn a [forked subagent](/docs/en/sub-agents#fork-the-current-conversation): a background subagent that inherits the full conversation and works on the task while you keep working. Its result returns to this conversation when it finishes. To copy the conversation into a separate background session instead, use `/fork`. When [agent view is turned off](/docs/en/agent-view#turn-off-agent-view), `/subtask` isn't available and `/fork` spawns the forked subagent instead |
| `/tags [tag=value ...\|clear]` | Choose up to five of your admin's tags for this session's usage reports. Run `/tags` alone to pick from a list. Available on Enterprise plans, depending on your organization's [data and compliance setup](https://support.claude.com/en/articles/18251257-track-spend-by-cost-code-with-project-tags). Requires Claude Code v2.1.345 or later, a claude.ai sign-in, [feature-flag fetching](/docs/en/env-vars#features-that-need-feature-flag-fetching), and a tag with predefined values that's **Optional** or **Required** for **Chats and sessions**. Not available in [cloud sessions](/docs/en/claude-code-on-the-web) |
| `/tasks` | View and manage background work in the current session, including subagents that have finished. Also available as `/bashes` |
| `/team-onboarding` | Generate a team onboarding guide from your Claude Code usage history. Claude analyzes your sessions, commands, and MCP server usage from the past 30 days. It produces a markdown guide a teammate can paste as a first message to get set up quickly. For claude.ai subscribers on Team and Enterprise plans, it can also return a share link teammates can open directly in Claude Code |
| `/teleport` | Pull a [cloud session](/docs/en/claude-code-on-the-web#from-cloud-to-terminal) into this terminal. Opens a picker, then loads the conversation. Also available as `/tp`. Requires a claude.ai subscription |
| `/terminal-setup` | [Install a Shift+Enter keybinding for newlines](/docs/en/terminal-config#enter-multiline-prompts) in VS Code, Cursor, Devin Desktop, Alacritty, or Zed. In Apple Terminal, [turn off the audible bell](/docs/en/terminal-config#enable-option-key-shortcuts-on-macos) instead. In iTerm2, [turn on clipboard access so that `/copy` works](/docs/en/terminal-config#enable-option-key-shortcuts-on-macos) |
| `/theme` | Change the color theme. Includes an `auto` option that matches your terminal's light or dark background, light and dark variants, colorblind-accessible (daltonized) themes, ANSI themes that use your terminal's color palette, and any [custom themes](/docs/en/terminal-config#create-a-custom-theme) from `~/.claude/themes/` or plugins. Select **New custom theme…** to create one |
| `/tui [classic\|fullscreen]` | Set the terminal UI renderer and relaunch into it. `fullscreen` enables the [flicker-free alt-screen renderer](/docs/en/fullscreen). `default`, or `classic` on v2.1.327 or later, selects the classic renderer. With no argument, prints the active renderer |
| `/ultraplan <prompt>` | Removed. Use [plan mode](/docs/en/permission-modes#analyze-before-you-edit-with-plan-mode) instead. Previously sent a planning task to a [cloud session](/docs/en/claude-code-on-the-web) for review in your browser |
| `/ultrareview [PR or branch]` | Run a deep, multi-agent code review in a cloud sandbox with [ultrareview](/docs/en/ultrareview). Pass a PR reference to review that pull request, or a base branch or commit to change the comparison base. The preferred invocation is `/code-review ultra`, and `/ultrareview` is an alias. Includes 3 free runs on Pro, Max, and Ultra, then requires [usage credits](https://support.claude.com/en/articles/12429409-extra-usage-for-paid-claude-plans) |
| `/update-config [request]` | **[Skill](/docs/en/skills#bundled-skills).** Describe a settings change, such as allowing a command, setting an environment variable, or adding a [hook](/docs/en/hooks), and Claude edits the matching [`settings.json`](/docs/en/settings) file. For options such as theme and model, use `/config` instead |
| `/upgrade` | Open the upgrade page in your browser to switch to a higher plan tier. When no browser can open the page, for example over SSH, the command prints the page's URL above its sign-in prompt. Printing the URL requires Claude Code v2.1.323 or later |
| `/usage` | Show session cost, plan usage limits, and activity stats. On a Pro, Max, Ultra, Team, or Enterprise plan, includes a [breakdown of what counts against your plan limits](/docs/en/costs#plan-usage-breakdown). Behind a Claude apps gateway that tracks spend, shows [your spend through the gateway](/docs/en/claude-apps-gateway-spend-limits#usage-warnings-in-claude-code). `/cost` and `/stats` are aliases |
| `/usage-credits` | Configure usage credits, or request them from your admin, when you hit a limit. Opens your [usage-credits billing settings](/docs/en/costs#add-usage-credits-to-your-subscription) in the browser. Team and Enterprise members without billing access instead send a usage-credits request to their admin from the CLI. At a terminal where no browser can open the page, for example over SSH, the command prints the URL. Printing it requires Claude Code v2.1.205 or later. Previously `/extra-usage` |
| `/verify` | **[Skill](/docs/en/skills#bundled-skills).** Confirm a code change does what it should by building your project's app, running it, and observing the result, rather than relying on tests or type checks. See [Run and verify your app](/docs/en/skills#run-and-verify-your-app) |
| `/vim` | Removed in v2.1.92. To toggle between Vim and Normal editing modes, use `/config` → Editor mode |
| `/voice [hold\|tap\|off]` | Toggle [voice dictation](/docs/en/voice-dictation), or enable it in a specific mode. Requires a Claude.ai account |
| `/web-setup` | Connect your GitHub account for [cloud sessions](/docs/en/web-quickstart#connect-from-your-terminal) using your local `gh` CLI credentials |
| `/whiteboard [brief]` | **[Skill](/docs/en/skills#bundled-skills).** Make a new whiteboard from your brief as a [Claude Whiteboards](https://support.claude.com/en/articles/18324319-get-started-with-claude-whiteboards) artifact, for example `/whiteboard a service map of the checkout flow`. Requires Claude Code v2.1.323 or later, a session where [artifacts are available](/docs/en/artifacts#availability), and an account where the [Whiteboards template is available](/docs/en/artifacts#start-from-a-slides-design-or-docs-template). When your organization has that template off, the command doesn't appear, so ask an Owner to [turn it on](https://support.claude.com/en/articles/16994751-artifacts-admin-guide-for-team-and-enterprise-plans#h_6e06d8f1a8) |
| `/workflow-authoring` | **[Skill](/docs/en/skills#bundled-skills).** Load the reference for writing [dynamic workflow](/docs/en/workflows) scripts: the script API, resume behavior, quality patterns, and worked examples. Claude normally loads it on its own before writing a script; run it yourself before [editing a saved script by hand](/docs/en/workflows#edit-a-saved-script). Available when dynamic workflows are enabled, and requires Claude Code v2.1.248 or later |
| `/workflows` | Open the [workflow](/docs/en/workflows#watch-the-run) progress view to watch, pause, resume, or save running and completed workflows |

## How the command menu matches what you type

Claude Code filters the `/` menu as you type. Each bullet below covers one thing you might notice while filtering:

* **Highlighting**: Claude Code highlights the top suggestion only when the letters after the `/` match a command's name or alias, from the start of the name or from a word within it, ignoring the `:`, `_`, and `-` separators. Typing `/adddir` highlights `/add-dir`, and typing `/new` highlights `/clear` through its alias. Press `Enter` to run the highlighted suggestion. These highlighting rules require Claude Code v2.1.236 or later.
* **After a typo**: Claude Code highlights nothing. The close matches stay listed, and you can pick one with `Tab` or the arrow keys, but `Enter` submits your text as typed and reports [Unknown command](/docs/en/errors#unknown-command).
* **Commands that aren't available to you**: Claude Code leaves most of them out of the menu. When nothing matches, Claude Code shows `No commands match "/name"`. If you submit an unavailable command, you see [Unknown command](/docs/en/errors#unknown-command) or a message that says why the command is unavailable.
* **Hidden commands**: Claude Code keeps a few available commands, such as `/heapdump`, out of the menu by design. A partial name never brings a hidden command into the menu: if the partial matches nothing visible, Claude Code shows the same no-match message. Claude Code lists the command only once you've typed its full name, and submitting the full name runs it.

## MCP prompts

MCP servers can expose prompts that appear as commands. See [MCP prompts](/docs/en/mcp#use-mcp-prompts-as-commands) for details.

## See also

* [Skills](/docs/en/skills): create your own commands
* [Interactive mode](/docs/en/interactive-mode): keyboard shortcuts, Vim mode, and command history
* [CLI reference](/docs/en/cli-reference): launch-time flags