# Environment variables
Source: https://code.claude.com/docs/en/env-vars

Reference for environment variables that control Claude Code behavior.

Environment variables can control Claude Code behavior such as model selection, authentication, request routing, and feature toggles. Many of the same behaviors can also be configured through a [settings file](/docs/en/settings) field, a [CLI flag](/docs/en/cli-reference), or an in-session command like `/model`.

This page covers how to:

* [Set environment variables](#set-environment-variables) in your shell or in a settings file
* [Check which value applies](#precedence) when a behavior can be set more than one way
* [Look up the variables Claude Code reads](#variables)
* [See which features stop working](#features-that-need-feature-flag-fetching) when a variable turns feature-flag fetching off

## Set environment variables

A variable you set in your shell lasts for that terminal session, while a variable in a settings file applies every time `claude` runs.

### Set variables in your shell

Set the variable before launching `claude`:

> [tab] macOS, Linux, WSL
>
> ```bash theme={null}
> export API_TIMEOUT_MS="1200000"
> claude
> ```
>
> To set it for every session, add the `export` line to `~/.bashrc`, `~/.zshrc`, or your shell's profile file.

> [tab] Windows PowerShell
>
> ```powershell theme={null}
> $env:API_TIMEOUT_MS = "1200000"
> claude
> ```
>
> To set it for every session, run `[Environment]::SetEnvironmentVariable("API_TIMEOUT_MS", "1200000", "User")` and open a new terminal.

> [tab] Windows CMD
>
> ```batch theme={null}
> set API_TIMEOUT_MS=1200000
> claude
> ```
>
> To set it for every session, run `setx API_TIMEOUT_MS "1200000"` and open a new terminal.

The assignment line prints nothing on success. To confirm the variable is set, print it in the same shell:

> [tab] macOS, Linux, WSL
>
> ```bash theme={null}
> echo $API_TIMEOUT_MS
> ```

> [tab] Windows PowerShell
>
> ```powershell theme={null}
> echo $env:API_TIMEOUT_MS
> ```

> [tab] Windows CMD
>
> ```batch theme={null}
> echo %API_TIMEOUT_MS%
> ```

### Set variables in settings files

Add variables under the `env` key in a `settings.json` file, creating the file if it doesn't exist. Claude Code reads them directly from the file, so they take effect no matter how `claude` was launched. A running session applies new and changed values to its environment when you save the file, but a feature that reads its variables once at startup, such as [OpenTelemetry monitoring](/docs/en/monitoring-usage), keeps its startup values until you relaunch. Removing a variable from the file doesn't unset it in a running session; the removal takes effect the next time you launch `claude`.

```json ~/.claude/settings.json theme={null}
{
  "env": {
    "API_TIMEOUT_MS": "1200000",
    "BASH_DEFAULT_TIMEOUT_MS": "300000"
  }
}
```

Claude Code copies these values into its environment as written. No shell processes them, so shorthand such as `~` or `$HOME` stays as typed. For a variable that takes a path, such as `CLAUDE_CONFIG_DIR`, write the absolute path: `"CLAUDE_CONFIG_DIR": "/home/you/.claude-work"`.

The file you choose controls who the variables apply to:

| File | Applies to |
| :- | :- |
| `~/.claude/settings.json` | You, in every project |
| `.claude/settings.json` | Everyone working in the project, checked into source control |
| `.claude/settings.local.json` | You, in this project only, gitignored when Claude Code saves a setting to it; add it to your gitignore if you create it by hand |
| Managed settings | Everyone in your organization, deployed by an admin |

See [Settings files](/docs/en/settings#where-settings-live) for where each file lives and [Settings precedence](/docs/en/settings#settings-precedence) for how they combine when more than one sets the same variable.

## Precedence

Some behaviors have both an environment variable and a dedicated settings key, and which one Claude Code reads first differs per key. For `ANTHROPIC_MODEL` and `CLAUDE_CODE_AUTO_CONNECT_IDE`, Claude Code reads the variable first and uses the `model` or `autoConnectIde` setting only when the variable is unset. For the pair you're setting, check the variable's row below and the key's entry on the [settings reference](/docs/en/settings-reference).

When the same variable is set in both your shell and a settings file `env` block, the settings file value applies in most sessions. Claude Code writes each `env` entry into the process environment, replacing the value inherited from the shell. [How `env` values interact with your shell](/docs/en/settings-reference#how-env-values-interact-with-your-shell) covers the sessions that keep the inherited value instead, and the [`env` setting](/docs/en/settings-reference#when-claude-code-applies-env-values) says when it applies them. A few variables are special-cased; the [`env` setting](/docs/en/settings-reference#env) lists the exceptions.

In a settings file you can set a variable but you can't remove one. To override a variable you can't unset, such as a stale `CLAUDE_CODE_USE_VERTEX` exported by a shell profile you don't control, set it to an empty string in the `env` block: `"CLAUDE_CODE_USE_VERTEX": ""`. Claude Code treats the empty value as unset for provider selection. Subprocesses still inherit the empty value.

Between settings files, `env` values follow [settings precedence](/docs/en/settings#settings-precedence), so a managed settings entry overrides the same variable in user or project settings. Project and local settings can't set some variables, such as `CLAUDE_CONFIG_DIR` and the OpenTelemetry exporter variables. [Variables Claude Code ignores in `env`](/docs/en/settings-reference#variables-claude-code-ignores-in-env) lists them, along with the OpenTelemetry off values that still apply.

How an environment variable interacts with CLI flags and in-session commands varies per feature: `--model` and `/model` override `ANTHROPIC_MODEL`, while `CLAUDE_CODE_EFFORT_LEVEL` overrides `--effort` and `/effort`. When a variable interacts with another configuration source, its row in the [Variables](#variables) list states the precedence or links to the page that documents it.

Claude Code reads shell environment variables at startup, so changes to them take effect the next time you launch `claude`. Variables set under the `env` key in settings files are reapplied to a running session when the file changes, with the startup-only exception described in [Set variables in settings files](#in-settings-files).

## Variables

Numeric variables such as timeouts, token budgets, and retry counts accept scientific notation and digit-separator spellings, except where a variable's row notes it takes plain digits only. For example, Claude Code reads `2e3` as 2000 and `64_000` as 64000.

> [!NOTE]
>
> For variables that turn a behavior on or off, set `1`, `true`, `yes`, or `on` to turn it on and `0`, `false`, `no`, or `off` to turn it off, in any casing.
>
> Some variables read only whether you set them at all, so any non-empty value including `0` turns the behavior on, and you turn the behavior off by unsetting the variable or setting it to an empty value. These variables work that way:
>
> * `CLAUDE_CODE_DISABLE_NONESSENTIAL_TRAFFIC`
> * `DISABLE_TELEMETRY`
> * `DISABLE_ERROR_REPORTING`
> * `CLAUDE_CODE_TMUX_TRUECOLOR`
>
> Each variable's row also states its own rule.

| Variable | Purpose |
| :- | :- |
| `ANTHROPIC_API_KEY` | API key sent as `X-Api-Key` header. When set, this key is used instead of your Claude Pro, Max, Ultra, Team, or Enterprise subscription even if you are logged in. In non-interactive mode (`-p`), the key is always used when present. In interactive mode, you are prompted to approve the key once before it overrides your subscription. To use your subscription instead, run `unset ANTHROPIC_API_KEY` |
| `ANTHROPIC_AUTH_TOKEN` | Custom value for the `Authorization` header (the value you set here will be prefixed with `Bearer `) |
| `ANTHROPIC_AWS_API_KEY` | Workspace API key for [Claude Platform on AWS](/docs/en/claude-platform-on-aws), generated in the AWS Console. Sent as `x-api-key` and takes precedence over AWS SigV4 |
| `ANTHROPIC_AWS_BASE_URL` | Override the [Claude Platform on AWS](/docs/en/claude-platform-on-aws) endpoint URL. Use for custom regions or when routing through an [LLM gateway](/docs/en/llm-gateway). Defaults to `https://aws-external-anthropic.{region}.api.aws`. Claude Code resolves the region with the [same precedence as on Amazon Bedrock](/docs/en/amazon-bedrock#3-configure-claude-code) |
| `ANTHROPIC_AWS_WORKSPACE_ID` | Required for [Claude Platform on AWS](/docs/en/claude-platform-on-aws). Sent on every request as the `anthropic-workspace-id` header |
| `ANTHROPIC_BASE_URL` | Override the API endpoint to route requests through a proxy or gateway. For what happens when that gateway rejects MCP tool search, see [Tool search through an LLM gateway](/docs/en/mcp#tool-search-through-a-gateway). [Remote Control](/docs/en/remote-control#requirements) is disabled when this points at a host other than `api.anthropic.com`, matching its behavior on Amazon Bedrock, Google Cloud's Agent Platform, and Microsoft Foundry |
| `ANTHROPIC_BEDROCK_BASE_URL` | Override the Amazon Bedrock endpoint URL. Use for custom Amazon Bedrock endpoints or when routing through an [LLM gateway](/docs/en/llm-gateway). See [Amazon Bedrock](/docs/en/amazon-bedrock) |
| `ANTHROPIC_BEDROCK_MANTLE_BASE_URL` | Override the Amazon Bedrock Mantle endpoint URL. See [Mantle endpoint](/docs/en/amazon-bedrock#use-the-mantle-endpoint) |
| `ANTHROPIC_BEDROCK_REGION_PREFIX` | Cross-region inference profile prefix (`us`, `eu`, `apac`, `jp`, `au`, or `global`) Claude Code tries first instead of the one derived from the AWS region. Ignored in AWS GovCloud regions. Requires Claude Code v2.1.224 or later. See [Amazon Bedrock](/docs/en/amazon-bedrock#cross-region-inference-profile-prefixes) |
| `ANTHROPIC_BEDROCK_SERVICE_TIER` | Amazon Bedrock [service tier](https://docs.aws.amazon.com/bedrock/latest/userguide/service-tiers-inference.html) (`default`, `flex`, or `priority`). See [Amazon Bedrock](/docs/en/amazon-bedrock#service-tiers) |
| `ANTHROPIC_BETAS` | Comma-separated list of additional `anthropic-beta` header values to include in API requests. Claude Code already sends the beta headers it needs; use this to opt into an [Anthropic API beta](https://platform.claude.com/docs/en/api/beta-headers) before Claude Code adds native support. Unlike the [`--betas` flag](/docs/en/cli-reference#cli-flags), which requires API key authentication, this variable also works with a claude.ai subscription |
| `ANTHROPIC_CONFIG_DIR` | Override the path of the Anthropic configuration directory that contains your [Anthropic profiles](/docs/en/authentication#anthropic-profiles-and-federation-credentials) |
| `ANTHROPIC_CUSTOM_HEADERS` | Custom headers to add to requests (`Name: Value` format, newline-separated for multiple headers). If a name or value contains a character an HTTP header can't carry, such as a curly quote or a zero-width space, the request fails with an error that identifies the pair by position. Requires Claude Code v2.1.227 or later. [Invalid request header value](/docs/en/errors#invalid-request-header-value) lists the exact character set and where the check runs. A value that sets a credential, org or tenant, routing, or API-behavior header, such as `Authorization` or `Host`, counts as a [setting that needs approval](/docs/en/server-managed-settings#environment-variables-and-the-approval-dialog) when server-managed settings deliver it. From project or local settings, such a value follows the [rules for when `env` values apply](/docs/en/settings-reference#when-claude-code-applies-env-values) |
| `ANTHROPIC_CUSTOM_MODEL_OPTION` | Model ID to add as a custom entry in the `/model` picker. Use this to make a non-standard or gateway-specific model selectable without replacing built-in aliases. See [Model configuration](/docs/en/model-config#add-a-custom-model-option) |
| `ANTHROPIC_CUSTOM_MODEL_OPTION_DESCRIPTION` | Display description for the custom model entry in the `/model` picker. Defaults to `Custom model (<model-id>)` when not set |
| `ANTHROPIC_CUSTOM_MODEL_OPTION_NAME` | Display name for the custom model entry in the `/model` picker. When not set, the entry shows the model's name if Claude Code [recognizes the ID](/docs/en/model-config#customize-pinned-model-display-and-capabilities), and the model ID otherwise |
| `ANTHROPIC_CUSTOM_MODEL_OPTION_SUPPORTED_CAPABILITIES` | Comma-separated list of [capabilities](/docs/en/model-config#customize-pinned-model-display-and-capabilities) the custom model supports, for example `effort,thinking`. See [Model configuration](/docs/en/model-config#customize-pinned-model-display-and-capabilities) |
| `ANTHROPIC_DEFAULT_FABLE_MODEL` | Model ID that the `fable` alias resolves to, and the ID Claude Code recognizes as a Fable model for [automatic model fallback](/docs/en/model-config#automatic-model-fallback) on third-party providers. See [Model configuration](/docs/en/model-config#environment-variables) |
| `ANTHROPIC_DEFAULT_FABLE_MODEL_DESCRIPTION` | Display description for the pinned Fable model in the `/model` picker. When not set, the row shows a default description that begins `Custom Fable model`. See [Model configuration](/docs/en/model-config#customize-pinned-model-display-and-capabilities) |
| `ANTHROPIC_DEFAULT_FABLE_MODEL_NAME` | Display name for the pinned Fable model in the `/model` picker. When not set, the row shows the model's name if Claude Code recognizes the pinned ID, and the pinned ID otherwise. See [Model configuration](/docs/en/model-config#customize-pinned-model-display-and-capabilities) |
| `ANTHROPIC_DEFAULT_FABLE_MODEL_SUPPORTED_CAPABILITIES` | Comma-separated list of [capabilities](/docs/en/model-config#customize-pinned-model-display-and-capabilities) the pinned Fable model supports, for example `effort,thinking`. See [Model configuration](/docs/en/model-config#customize-pinned-model-display-and-capabilities) |
| `ANTHROPIC_DEFAULT_HAIKU_MODEL` | Model ID that the `haiku` alias resolves to, also used for [background functionality](/docs/en/costs#background-token-usage). See [Model configuration](/docs/en/model-config#environment-variables) |
| `ANTHROPIC_DEFAULT_HAIKU_MODEL_DESCRIPTION` | Display description for the pinned Haiku model in the `/model` picker. When not set, the row shows a default description that begins `Custom Haiku model`. See [Model configuration](/docs/en/model-config#customize-pinned-model-display-and-capabilities) |
| `ANTHROPIC_DEFAULT_HAIKU_MODEL_NAME` | Display name for the pinned Haiku model in the `/model` picker. When not set, the row shows the model's name if Claude Code recognizes the pinned ID, and the pinned ID otherwise. See [Model configuration](/docs/en/model-config#customize-pinned-model-display-and-capabilities) |
| `ANTHROPIC_DEFAULT_HAIKU_MODEL_SUPPORTED_CAPABILITIES` | Comma-separated list of [capabilities](/docs/en/model-config#customize-pinned-model-display-and-capabilities) the pinned Haiku model supports, for example `effort,thinking`. See [Model configuration](/docs/en/model-config#customize-pinned-model-display-and-capabilities) |
| `ANTHROPIC_DEFAULT_MODEL` | Model that new sessions start on by default. Requires Claude Code v2.1.236 or later. See [Set a default model for new sessions](/docs/en/model-config#set-a-default-model-for-new-sessions) |
| `ANTHROPIC_DEFAULT_OPUS_MODEL` | Model ID that the `opus` alias resolves to, and that `opusplan` uses while Plan Mode is active. See [Model configuration](/docs/en/model-config#environment-variables) |
| `ANTHROPIC_DEFAULT_OPUS_MODEL_DESCRIPTION` | Display description for the pinned Opus model in the `/model` picker. When not set, the row shows a default description that begins `Custom Opus model`. See [Model configuration](/docs/en/model-config#customize-pinned-model-display-and-capabilities) |
| `ANTHROPIC_DEFAULT_OPUS_MODEL_NAME` | Display name for the pinned Opus model in the `/model` picker. When not set, the row shows the model's name if Claude Code recognizes the pinned ID, and the pinned ID otherwise. See [Model configuration](/docs/en/model-config#customize-pinned-model-display-and-capabilities) |
| `ANTHROPIC_DEFAULT_OPUS_MODEL_SUPPORTED_CAPABILITIES` | Comma-separated list of [capabilities](/docs/en/model-config#customize-pinned-model-display-and-capabilities) the pinned Opus model supports, for example `effort,thinking`. See [Model configuration](/docs/en/model-config#customize-pinned-model-display-and-capabilities) |
| `ANTHROPIC_DEFAULT_SONNET_MODEL` | Model ID that the `sonnet` alias resolves to, and that `opusplan` uses when Plan Mode is not active. See [Model configuration](/docs/en/model-config#environment-variables) |
| `ANTHROPIC_DEFAULT_SONNET_MODEL_DESCRIPTION` | Display description for the pinned Sonnet model in the `/model` picker. When not set, the row shows a default description that begins `Custom Sonnet model`. See [Model configuration](/docs/en/model-config#customize-pinned-model-display-and-capabilities) |
| `ANTHROPIC_DEFAULT_SONNET_MODEL_NAME` | Display name for the pinned Sonnet model in the `/model` picker. When not set, the row shows the model's name if Claude Code recognizes the pinned ID, and the pinned ID otherwise. See [Model configuration](/docs/en/model-config#customize-pinned-model-display-and-capabilities) |
| `ANTHROPIC_DEFAULT_SONNET_MODEL_SUPPORTED_CAPABILITIES` | Comma-separated list of [capabilities](/docs/en/model-config#customize-pinned-model-display-and-capabilities) the pinned Sonnet model supports, for example `effort,thinking`. See [Model configuration](/docs/en/model-config#customize-pinned-model-display-and-capabilities) |
| `ANTHROPIC_FEDERATION_RULE_ID` | Federation rule ID for [Workload Identity Federation](https://platform.claude.com/docs/en/manage-claude/workload-identity-federation). Set it together with `ANTHROPIC_ORGANIZATION_ID`. See [authentication precedence](/docs/en/authentication#authentication-precedence) |
| `ANTHROPIC_FOUNDRY_API_KEY` | API key for Microsoft Foundry authentication (see [Microsoft Foundry](/docs/en/microsoft-foundry#use-an-api-key)) |
| `ANTHROPIC_FOUNDRY_AUTH_TOKEN` | Bearer token for Microsoft Foundry authentication, such as a Microsoft Entra access token. Claude Code sends it as the `Authorization: Bearer` header. Takes precedence over `ANTHROPIC_FOUNDRY_API_KEY` and over the Azure default credential chain. See [Microsoft Foundry](/docs/en/microsoft-foundry#use-a-bearer-token) |
| `ANTHROPIC_FOUNDRY_BASE_URL` | Full base URL for the Microsoft Foundry resource (for example, `https://my-resource.services.ai.azure.com/anthropic`). Alternative to `ANTHROPIC_FOUNDRY_RESOURCE` (see [Microsoft Foundry](/docs/en/microsoft-foundry)) |
| `ANTHROPIC_FOUNDRY_RESOURCE` | Microsoft Foundry resource name (for example, `my-resource`). Claude Code [refuses a URL or host name](/docs/en/errors#anthropic-foundry-resource-must-be-a-foundry-resource-name). Required if `ANTHROPIC_FOUNDRY_BASE_URL` is not set (see [Microsoft Foundry](/docs/en/microsoft-foundry)) |
| `ANTHROPIC_GOOGLE_CLOUD_BASE_URL` | Override the [Claude Models on Google Cloud (Anthropic managed)](/docs/en/claude-models-on-google-cloud-anthropic-managed) endpoint URL, for example when routing through an [LLM gateway](/docs/en/llm-gateway) |
| `ANTHROPIC_GOOGLE_CLOUD_LOCATION` | Google Cloud location that Claude Code puts in the [Claude Models on Google Cloud (Anthropic managed)](/docs/en/claude-models-on-google-cloud-anthropic-managed) request URL. Defaults to `global` |
| `ANTHROPIC_GOOGLE_CLOUD_PROJECT` | Google Cloud project ID for [Claude Models on Google Cloud (Anthropic managed)](/docs/en/claude-models-on-google-cloud-anthropic-managed) |
| `ANTHROPIC_GOOGLE_CLOUD_WORKSPACE_ID` | Workspace ID for [Claude Models on Google Cloud (Anthropic managed)](/docs/en/claude-models-on-google-cloud-anthropic-managed). Required, unless you're on v2.1.307 or later and `ANTHROPIC_GOOGLE_CLOUD_BASE_URL` is set |
| `ANTHROPIC_MODEL` | Name of the model setting to use (see [Model Configuration](/docs/en/model-config#setting-your-model)) |
| `ANTHROPIC_ORGANIZATION_ID` | Organization ID for [Workload Identity Federation](https://platform.claude.com/docs/en/manage-claude/workload-identity-federation). Set it together with `ANTHROPIC_FEDERATION_RULE_ID`. See [authentication precedence](/docs/en/authentication#authentication-precedence) |
| `ANTHROPIC_PROFILE` | Name of the Anthropic profile to authenticate with, such as one created by [`ant auth login`](https://platform.claude.com/docs/en/cli-sdks-libraries/cli/authentication) or by [signing in to a Console account without an API key](/docs/en/authentication#sign-in-without-an-api-key). See [authentication precedence](/docs/en/authentication#authentication-precedence) |
| `ANTHROPIC_SMALL_FAST_MODEL` | \[DEPRECATED] Name of [Haiku-class model for background tasks](/docs/en/costs) |
| `ANTHROPIC_SMALL_FAST_MODEL_AWS_REGION` | Override AWS region for the Haiku-class model when using Amazon Bedrock or Amazon Bedrock Mantle. On Amazon Bedrock, this only takes effect when `ANTHROPIC_DEFAULT_HAIKU_MODEL` or the deprecated `ANTHROPIC_SMALL_FAST_MODEL` is also set, since Amazon Bedrock otherwise runs background tasks on the [default Sonnet model or the primary model](/docs/en/amazon-bedrock#4-pin-model-versions) in the session region |
| `ANTHROPIC_VERTEX_BASE_URL` | Override Google Cloud's Agent Platform endpoint URL. Use for custom Google Cloud's Agent Platform endpoints or when routing through an [LLM gateway](/docs/en/llm-gateway). See [Google Cloud's Agent Platform](/docs/en/google-vertex-ai) |
| `ANTHROPIC_VERTEX_PROJECT_ID` | GCP project ID that Google Cloud's Agent Platform requests are addressed to. See [Configure GCP credentials](/docs/en/google-vertex-ai#3-configure-gcp-credentials) |
| `ANTHROPIC_WORKSPACE_ID` | Workspace ID for [workload identity federation](https://platform.claude.com/docs/en/manage-claude/workload-identity-federation). Set this when your federation rule is scoped to more than one workspace so the token exchange knows which workspace to target |
| `API_FORCE_IDLE_TIMEOUT` | Override the 5-minute body idle timeout that aborts a streaming model response when no bytes arrive. Set to `0` to turn the timeout off, for example when a slow [gateway](/docs/en/llm-gateway) or local model pauses longer than 5 minutes between chunks, or `1` to keep it on for every provider. When unset, the timeout is active on providers other than the direct Anthropic API, [Claude Platform on AWS](/docs/en/claude-platform-on-aws), and Amazon Bedrock with `CLAUDE_ENABLE_BYTE_WATCHDOG_BEDROCK=1` set. The [stream watchdogs](/docs/en/network-config#streaming-idle-watchdogs) run independently of it and abort a long silent pause even when you set `0` here |
| `API_TIMEOUT_MS` | Time in milliseconds that each API request attempt has to receive its response headers. It doesn't limit how long a streaming response runs after that. The default is 600000, or 10 minutes, and the maximum is 2147483647. When you set a positive value, each attempt at a [non-streaming request](/docs/en/errors#streaming-response-ended-before-any-complete-data-was-received) has to finish within it. Increase this when requests time out on slow networks or when routing through a proxy. Set to `0` to remove this limit, which requires Claude Code v2.1.305 or later. With `0`, a non-streaming attempt still times out after 300 seconds in a local session |
| `AWS_BEARER_TOKEN_BEDROCK` | Amazon Bedrock API key for authentication (see [Amazon Bedrock API keys](https://aws.amazon.com/blogs/machine-learning/accelerate-ai-development-with-amazon-bedrock-api-keys/)) |
| `BASH_DEFAULT_BACKGROUND_TIMEOUT_MS` | Set above `1800000` milliseconds to raise the 30-minute default [time limit](/docs/en/tools-reference#raise-the-time-limit-for-background-commands) for background commands in unattended sessions. Foreground timeouts stay the same. The value is capped at the background maximum, 2 hours by default. Ignored in a `-p` run whose prompt you pass as text. Requires Claude Code v2.1.336 or later |
| `BASH_DEFAULT_TIMEOUT_MS` | Default timeout for a foreground Bash or PowerShell tool command, in milliseconds (default: 120000, or 2 minutes). A value above the [default time limit for background commands](/docs/en/tools-reference#time-limit-for-background-commands) replaces that default in unattended sessions. The background time limit requires Claude Code v2.1.285 or later |
| `BASH_MAX_OUTPUT_LENGTH` | Maximum number of characters of bash output that Claude Code reads back into a command's result (default: 30000; maximum: 150000). If you set the [`bashOutputMaxChars`](/docs/en/settings-reference#bashoutputmaxchars) setting, Claude Code ignores this variable. See [Output limits](/docs/en/tools-reference#output-limits) |
| `BASH_MAX_TIMEOUT_MS` | Maximum timeout the model can set for a foreground Bash or PowerShell tool command, in milliseconds (default: 600000, or 10 minutes). The effective ceiling is the larger of this and `BASH_DEFAULT_TIMEOUT_MS`. An effective ceiling longer than 2 hours also becomes the maximum [time limit for background commands](/docs/en/tools-reference#time-limit-for-background-commands) in unattended sessions. The background time limit requires Claude Code v2.1.285 or later |
| `BETA_TRACING_ENDPOINT` | OTLP/HTTP endpoint for [detailed beta tracing](/docs/en/monitoring-usage#traces-beta): with `ENABLE_BETA_TRACING_DETAILED=1`, logs and traces go there instead of to the configured exporters. Set it in your shell, user settings, or managed settings. Ignored in [project and local settings](/docs/en/settings-reference#variables-claude-code-ignores-in-env) |
| `CCR_FORCE_BUNDLE` | Set to `1` to force [`claude --cloud`](/docs/en/claude-code-on-the-web#send-local-repositories-without-github) to bundle and upload your local repository. Requires [feature-flag fetching](#features-that-need-feature-flag-fetching) |
| `CLAUDECODE` | Set to `1` in subprocesses Claude Code spawns (Bash and PowerShell tools, tmux sessions, [hook](/docs/en/hooks) commands, [status line](/docs/en/statusline) commands, stdio [MCP server](/docs/en/mcp) subprocesses). IDE extensions also set this in their integrated terminals. Use to detect when a script is running inside a subprocess spawned by Claude Code. To check whether the current process was spawned directly by a tool call or hook, rather than inside a stdio MCP server that Claude Code started, use `CLAUDE_CODE_CHILD_SESSION` instead |
| `CLAUDE_AGENT_SDK_DISABLE_BUILTIN_AGENTS` | Set to `1` to disable all built-in [subagent](/docs/en/sub-agents) types such as Explore and Plan. Only applies in non-interactive mode (the `-p` flag). Useful for SDK users who want a blank slate. This also removes `general-purpose`, the subagent Claude Code runs when an Agent tool call omits `subagent_type`. Such a call then fails with [`subagent_type is required`](/docs/en/errors#subagent-type-is-required) |
| `CLAUDE_AGENT_SDK_MCP_NO_PREFIX` | Set to `1` to skip the `mcp__<server>__` prefix on tool names from SDK-created MCP servers. Tools use their original names. SDK usage only |
| `CLAUDE_ASYNC_AGENT_STALL_TIMEOUT_MS` | Stall timeout in milliseconds for subagents. Also covers [workflow agents](/docs/en/workflows#when-an-agent-stalls-and-restarts) on Claude Code v2.1.286 or later. Default `600000` (10 minutes); if you raise `CLAUDE_STREAM_IDLE_TIMEOUT_MS` while the stream watchdog is on, the default rises with it, as [Handle slow or stalled API responses](/docs/en/agent-sdk/typescript#handle-slow-or-stalled-api-responses) describes |
| `CLAUDE_AUTOCOMPACT_PCT_OVERRIDE` | Set the percentage (1-100) of the auto-compact window at which auto-compaction triggers. Lower values compact earlier in that window, and higher ones stop at its default threshold. It applies only in sessions that [compact before the model's context limit](/docs/en/model-config#context-window-and-auto-compaction). On [native 1M models](/docs/en/model-config#default-auto-compact-thresholds) outside cloud sessions, it makes the default window 1M. Applies to both main conversations and subagents |
| `CLAUDE_AUTO_BACKGROUND_TASKS` | Set to `1` to force-enable automatic backgrounding of long-running agent tasks. When enabled, a [subagent](/docs/en/sub-agents#run-subagents-in-foreground-or-background) moves to the background after running for approximately two minutes. If Claude queued a tool call such as a file edit behind the subagent, the subagent finishes in the foreground before that call starts. Also enables [automatic backgrounding of long MCP tool calls](/docs/en/mcp#automatic-backgrounding-of-long-tool-calls) in non-interactive mode on Claude Code v2.1.212 or later |
| `CLAUDE_AX_ANNOUNCEMENT_HOLD_MS` | In [screen reader mode](/docs/en/accessibility), how many milliseconds the screen stops updating after you approve a plan. Default `1000`. Claude Code caps the hold at `10000`. Ignored in [project and local settings](/docs/en/settings-reference#variables-claude-code-ignores-in-env). Requires Claude Code v2.1.288 or later |
| `CLAUDE_AX_PREPARK_MS` | In [screen reader mode](/docs/en/accessibility), how many milliseconds Claude Code waits before it writes a new or changed line. Default `0`, so Claude Code doesn't wait. Before v2.1.287, the default was `50`. Claude Code caps the wait at `5000`. Ignored in [project and local settings](/docs/en/settings-reference#variables-claude-code-ignores-in-env). Requires Claude Code v2.1.233 or later |
| `CLAUDE_AX_SCREEN_READER` | Set to `1` to render screen-reader friendly output: flat text without decorative borders or animations. Set to `0` to force screen-reader mode off even when [`axScreenReader`](/docs/en/settings-reference#axscreenreader) is `true`. The [`--ax-screen-reader`](/docs/en/cli-reference#cli-flags) flag takes precedence. Ignored in [project and local settings](/docs/en/settings-reference#variables-claude-code-ignores-in-env). Requires Claude Code v2.1.181 or later |
| `CLAUDE_AX_STARTUP_QUIET_MS` | In [screen reader mode](/docs/en/accessibility), how many milliseconds Claude Code holds the first interface render after the startup confirmation line. Your screen reader can then speak the line in full before new output interrupts it. Default `3000`. Set `0` to render immediately. Claude Code caps the hold at `600000` (10 minutes). Your first keystroke ends the hold early. Ignored in [project and local settings](/docs/en/settings-reference#variables-claude-code-ignores-in-env). Requires Claude Code v2.1.217 or later |
| `CLAUDE_BASH_MAINTAIN_PROJECT_WORKING_DIR` | Return to the original working directory after each Bash or PowerShell command in the main session |
| `CLAUDE_BYTE_STREAM_IDLE_TIMEOUT_MS` | Timeout in milliseconds for the byte-level streaming idle watchdog; when set, it takes precedence over `CLAUDE_STREAM_IDLE_TIMEOUT_MS` for that watchdog and leaves the event-level watchdog unchanged. Claude Code clamps this variable to between 10 seconds and 30 minutes |
| `CLAUDE_CLIENT_PRESENCE_FILE` | Path to a file that an external tool, such as a screen-lock listener, creates when you unlock your screen and deletes when you lock it. While the file exists, Claude Code skips [Remote Control mobile push notifications](/docs/en/remote-control#mobile-push-notifications) for permission prompts and questions, except in [server mode](/docs/en/remote-control#start-a-remote-control-session). Requires Claude Code v2.1.181 or later |
| `CLAUDE_CODE_ACCESSIBILITY` | Set to `1` to keep the native terminal cursor visible and disable the inverted-text cursor indicator. Allows screen magnifiers like macOS Zoom to track cursor position |
| `CLAUDE_CODE_ADDITIONAL_DIRECTORIES_CLAUDE_MD` | Set to `1` to load memory files from directories specified with `--add-dir`. Loads `CLAUDE.md`, `.claude/CLAUDE.md`, `.claude/rules/*.md`, and `CLAUDE.local.md`. By default, additional directories do not load memory files |
| `CLAUDE_CODE_ALT_SCREEN_FULL_REPAINT` | Set to `1` to repaint the entire screen on every frame in [fullscreen rendering](/docs/en/fullscreen) instead of sending incremental updates. Use this if fullscreen mode shows stale or misplaced text fragments. Claude Code enables this automatically for background sessions and [agent view](/docs/en/agent-view) on Windows |
| `CLAUDE_CODE_ALWAYS_ENABLE_EFFORT` | Set to `1` to send the [effort](/docs/en/model-config#adjust-effort-level) parameter with every request, even when Claude Code does not recognize the model ID as effort-capable. Use this when routing through an [LLM gateway](/docs/en/llm-gateway) or third-party provider that serves models under custom identifiers. Models that reject the effort parameter at the API, including Claude Opus 4.1, Claude Sonnet 4.5, Claude Haiku 4.5, and earlier models, are still excluded so requests do not fail |
| `CLAUDE_CODE_API_KEY_HELPER_TTL_MS` | Interval in milliseconds at which credentials should be refreshed (when using [`apiKeyHelper`](/docs/en/settings-reference#apikeyhelper)) |
| `CLAUDE_CODE_ARTIFACT_AUTO_OPEN` | Set to `0` to stop Claude Code from opening the browser automatically when a new [artifact](/docs/en/artifacts#create-an-artifact) is published |
| `CLAUDE_CODE_ARTIFACT_COMMENTS` | Set to `0` to stop Claude Code from watching for [comments on an artifact](/docs/en/artifacts#collect-comments-on-an-artifact), and the [`Artifact` tool](/docs/en/tools-reference) from reading and replying to them. Has no effect when `CLAUDE_CODE_DISABLE_NONESSENTIAL_TRAFFIC` has [turned artifacts off](/docs/en/artifacts#availability). Requires Claude Code v2.1.221 or later |
| `CLAUDE_CODE_ARTIFACT_COMMENTS_AUTOREACT` | Set to `0` to stop Claude [replying on its own to comments sent to it](/docs/en/artifacts#let-claude-reply-to-comments-on-its-own). Requires Claude Code v2.1.228 or later |
| `CLAUDE_CODE_ARTIFACT_PUBLISH_EDITS` | Set to `0` to stop Claude from [applying small changes](/docs/en/artifacts#turn-off-one-step-artifact-updates) to an artifact's local file as part of publishing it. Requires Claude Code v2.1.300 or later |
| `CLAUDE_CODE_ATTRIBUTION_HEADER` | Set to `0` to omit the [attribution block](/docs/en/llm-gateway-protocol#system-prompt-attribution-block), which carries the client version and a prompt fingerprint, from the start of the system prompt. Caching on a direct connection to the Anthropic API is unaffected either way. In some direct-connection setups, Claude Code keeps the block on [auto mode](/docs/en/permission-modes#eliminate-prompts-with-auto-mode) classifier requests even when you set `0`. In [System prompt attribution block](/docs/en/llm-gateway-protocol#system-prompt-attribution-block), check which connections and credentials this covers. Before v2.1.181 the block included a per-request token on custom base URLs and Microsoft Foundry connections, so on those versions set it to `0` when your LLM gateway caches on the request body or forwards requests to a third-party provider, or when you connect to Microsoft Foundry directly |
| `CLAUDE_CODE_ATTRIBUTION_PROJECT` | Name the claude.ai Project your usage is reported under: its UUID or ID. Set it in the launch environment. Takes precedence over [`/project`](/docs/en/settings-reference#set-the-claude-ai-project-for-a-session), [`attributionProject`](/docs/en/settings-reference#attributionproject) and your organization's default, and is sent under the same conditions as the `attributionProject` setting. Requires Claude Code v2.1.305 or later |
| `CLAUDE_CODE_AUTO_BACKGROUND_TIMEOUT_MS` | Milliseconds after which a foreground Bash or PowerShell command in the main conversation [moves to the background](/docs/en/tools-reference#foreground-commands-that-move-to-the-background), if that's sooner than the command's timeout. Unset by default. The minimum is `2000` |
| `CLAUDE_CODE_AUTO_BACKGROUND_WORKER_CHECKIN_SECONDS` | Removed in v2.1.283. Use `CLAUDE_CODE_WORKER_CHECKIN_SCHEDULE` instead |
| `CLAUDE_CODE_AUTO_COMPACT_WINDOW` | Set the auto-compact window, which is how full the context gets before compaction, to a token count of `100000` or more. Suffixed values such as `200k` require v2.1.304 or later. For precedence over the other ways to set the window, see [Set the auto-compact window](/docs/en/model-config#set-the-auto-compact-window) |
| `CLAUDE_CODE_AUTO_CONNECT_IDE` | Override automatic [IDE connection](/docs/en/vs-code-settings#run-cli-in-vs-code). By default, Claude Code connects automatically when launched inside a supported IDE's integrated terminal. Set to `false` to prevent this. Set to `true` to force a connection attempt when auto-detection fails, such as when tmux obscures the parent terminal. Takes precedence over the [`autoConnectIde`](/docs/en/settings-reference#autoconnectide) global config setting |
| `CLAUDE_CODE_AUTO_MODE_MODEL` | Sets the model for the classifier requests Claude Code sends in [auto mode](/docs/en/permission-modes#eliminate-prompts-with-auto-mode). Use a full model ID such as `claude-sonnet-4-6`. For the cases where Claude Code ignores it, see [Choose the classifier model](/docs/en/permission-modes#choose-the-classifier-model). Requires Claude Code v2.1.302 or later |
| `CLAUDE_CODE_AUTO_MODE_SERVER` | Controls whether Claude Code asks the server to [review auto mode actions](/docs/en/permission-modes#server-side-classifier-review). Set to `0` to stop asking the server. On a direct connection to the Anthropic API, requires v2.1.281 or later. From February 16, 2027, v2.1.345 or later [ignores the `0` outside cloud sessions](/docs/en/auto-mode-classifier-billing#when-the-fallback-ends). Requires Claude Code v2.1.271 or later. If your self-hosted runners run PR Steward, see [what PR Steward needs from them](/docs/en/pr-steward-setup#run-pr-steward-in-a-self-hosted-environment) |
| `CLAUDE_CODE_AUTOMOUNT_ROOTS` | Automount root folders for Claude Code to skip when it looks in the folders above your working directory for files such as `CLAUDE.md`, skills, and `.mcp.json`. Set it when those lookups wait on your automounter. Separate multiple paths with `:` on Unix or `;` on Windows, and give each as an absolute path with no symlink in it. Requires Claude Code v2.1.323 or later |
| `CLAUDE_CODE_AWS_CHAIN_RESOLVE_TIMEOUT_MS` | Time in milliseconds Claude Code waits for the AWS default credential provider chain to produce credentials before the request fails with [`AWS default-chain credential resolve timed out`](/docs/en/errors#aws-default-chain-credential-resolve-timed-out) (default: `60000`). Raise it when a step in your chain legitimately needs longer, such as a browser-based SSO sign-in with MFA through a wrapper like `aws-vault`. Applies on Amazon Bedrock, [Claude Platform on AWS](/docs/en/claude-platform-on-aws), and the [Mantle endpoint](/docs/en/amazon-bedrock#use-the-mantle-endpoint). See [credential caching and resolution timeout](/docs/en/amazon-bedrock#credential-caching-and-resolution-timeout). Requires Claude Code v2.1.207 or later |
| `CLAUDE_CODE_BASH_EDIT_DIFF` | Set to `0` to turn off the [diff of the files that changed while a Bash command ran](/docs/en/hooks#bash), or `1` to record it in every permission mode. Takes precedence over the [`bashEditDiffEnabled`](/docs/en/settings-reference#basheditdiffenabled) setting. Requires Claude Code v2.1.269 or later |
| `CLAUDE_CODE_BG_TASKS_REPORT_RUNNING` | Set to `0` to make a non-interactive session report an idle status to its host at every turn end, even while background work is still running. By default, the session keeps reporting a running status past turn end while background work such as a background agent or a [workflow](/docs/en/workflows) run is still live. This keeps a host that watches the status, such as a remote session list, from announcing that Claude is waiting for your input mid-work. Background shell commands, such as a dev server, don't hold the running status. The running-status default and the `0` opt-out require Claude Code v2.1.269 or later; on earlier versions, set `1` to hold the running status |
| `CLAUDE_CODE_BRIDGE_SESSION_ID` | Set automatically in Bash tool and [hook command](/docs/en/hooks) subprocesses while the session has an active [Remote Control](/docs/en/remote-control) connection, and removed when the connection ends. The value is the session's ID in `session_` form, the same identifier that appears in the session's `claude.ai/code` URL, so a script can link back to the session that ran it. Requires Claude Code v2.1.199 or later. In [cloud sessions](/docs/en/claude-code-on-the-web), read `CLAUDE_CODE_REMOTE_SESSION_ID` instead |
| `CLAUDE_CODE_BS_AS_CTRL_BACKSPACE` | Set to `0` to make Claude Code read the `0x08` byte, also written `^H`, as plain Backspace, or `1` to read it as Ctrl+Backspace. Either value replaces the platform default. By default, Claude Code reads it as Ctrl+Backspace on Windows, except when `TERM_PROGRAM` is `mintty` or `TERM` is `cygwin`, and as plain Backspace on macOS and Linux. Set `0` in a Windows terminal where [Backspace deletes a whole word](/docs/en/terminal-config#fix-backspace-deleting-a-whole-word-on-windows) |
| `CLAUDE_CODE_CERT_STORE` | Comma-separated list of CA certificate sources for TLS connections. `bundled` is the Mozilla CA set shipped with Claude Code. `system` is the operating system trust store, read only on runtimes with `tls.getCACertificates`: the native binary, or Node 22.15 or later for npm installs. See [CA certificate store](/docs/en/network-config#ca-certificate-store). Default is `bundled,system` |
| `CLAUDE_CODE_CHILD_SESSION` | Set to `1` in subprocesses Claude Code spawns via the Bash, PowerShell, and Monitor tools, [hook](/docs/en/hooks) commands, and [status line](/docs/en/statusline) commands. Not set for stdio [MCP server](/docs/en/mcp) subprocesses. Requires Claude Code v2.1.172 or later |
| `CLAUDE_CODE_CLIENT_CERT` | Path to client certificate file for mTLS authentication |
| `CLAUDE_CODE_CLIENT_KEY` | Path to client private key file for mTLS authentication |
| `CLAUDE_CODE_CLIENT_KEY_PASSPHRASE` | Passphrase for encrypted CLAUDE_CODE_CLIENT_KEY (optional) |
| `CLAUDE_CODE_CONFIG_LOCK_WAIT_MS` | Milliseconds that a command adding or removing a `user` or `local` scope MCP server, such as `claude mcp add`, keeps trying for the lock on `~/.claude.json` before it [fails](/docs/en/errors#mcp-server-was-not-saved-or-removed). With it unset, the command waits about 10 to 20 seconds, and a shorter value changes nothing. Requires Claude Code v2.1.318 or later |
| `CLAUDE_CODE_CONNECT_TIMEOUT_MS` | Removed in v2.1.186 and now a no-op. Previously set a separate timeout for the connect, TLS, and response-header phase of a streaming API request. Use `API_TIMEOUT_MS` instead. For the response-header phase of a streaming request, see `CLAUDE_STREAM_FIRST_BYTE_TIMEOUT_MS` |
| `CLAUDE_CODE_CUSTOM_HEADERS_HELPER_TTL_MS` | Interval in milliseconds after which Claude Code refreshes the headers from [`customHeadersHelper`](/docs/en/settings-reference#customheadershelper). Defaults to `300000`, or five minutes. Requires Claude Code v2.1.341 or later |
| `CLAUDE_CODE_DEBUG_LOGS_DIR` | Override the debug log file path. Requires debug mode to be enabled separately via `--debug`, `/debug`, or the `DEBUG` environment variable. The [`--debug-file`](/docs/en/cli-reference#cli-flags) flag does both at once. Defaults to `~/.claude/debug/<session-id>.txt` |
| `CLAUDE_CODE_DEBUG_LOG_LEVEL` | Minimum log level written to the debug log file. Values: `verbose`, `debug` (default), `info`, `warn`, `error`. Set to `verbose` to include high-volume diagnostics like full status line command output, or raise to `error` to reduce noise |
| `CLAUDE_CODE_DIM_BEHIND_DIALOGS` | Set to `0` to keep the conversation at full brightness behind command dialogs such as `/model` in [fullscreen rendering](/docs/en/fullscreen), or `1` to dim it unless `CLAUDE_CODE_ACCESSIBILITY` is `1`. Requires Claude Code v2.1.346 or later |
| `CLAUDE_CODE_DISABLE_1M_CONTEXT` | Set to `1` to turn off [1M context window](/docs/en/model-config#extended-context) support. Claude Code removes `[1m]` model variants from the model picker and holds models that run with the 1M window by default to a 200K window. See [Turn off 1M context](/docs/en/model-config#turn-off-1m-context). Useful for enterprise environments with compliance requirements. For its role in correcting the window for an unrecognized `[1m]` model ID, see [Correct the window for a gateway or custom model ID](/docs/en/model-config#correct-the-window-for-a-gateway-or-custom-model-id) |
| `CLAUDE_CODE_DISABLE_ACCOUNT_DIALOG` | Set to `1` to turn off the "This session belongs to another account" [dialog](/docs/en/sessions#session-owner-dialog). When you continue a session started under another account or organization, your current account receives the session's history, including the contents of files Claude read. Claude Code ignores this variable in project and local settings. Requires Claude Code v2.1.337 or later |
| `CLAUDE_CODE_DISABLE_ADAPTIVE_THINKING` | Set to `1` to disable [adaptive reasoning](/docs/en/model-config#adjust-effort-level) on Opus 4.6 and Sonnet 4.6 and fall back to the fixed thinking budget controlled by `MAX_THINKING_TOKENS`. Has no effect on [Fable models](/docs/en/model-config#extended-thinking), Sonnet 5 and later, Haiku 5.5, or Opus 4.7 and later, which always use adaptive reasoning |
| `CLAUDE_CODE_DISABLE_ADVISOR_TOOL` | Set to `1` to disable the [advisor tool](/docs/en/advisor). The `/advisor` command becomes unavailable, any configured `advisorModel` is ignored, and the `--advisor` flag is accepted but has no effect, so existing scripts that pass it continue to work without errors |
| `CLAUDE_CODE_DISABLE_AGENT_PROGRESS_SUMMARIES` | Set to `1` to stop the requests that write [subagents](/docs/en/sub-agents)' progress summaries, such as "Running auth module tests". Those requests have `query_source` set to `agent_summary` in the [API request event](/docs/en/monitoring-usage#api-request-event). Subagents keep working without them. Overrides [`agentProgressSummaries`](/docs/en/agent-sdk/typescript#options): Agent SDK apps passing `true` get subagents' `task_progress` events without the `summary` field. Requires Claude Code v2.1.318 or later |
| `CLAUDE_CODE_DISABLE_AGENT_VIEW` | Set to `1` to turn off [background agents and agent view](/docs/en/agent-view): `claude agents`, `--bg`, `/background`, and the on-demand supervisor. Equivalent to the [`disableAgentView`](/docs/en/settings-reference#disableagentview) setting |
| `CLAUDE_CODE_DISABLE_ALTERNATE_SCREEN` | Set to `1` to disable [fullscreen rendering](/docs/en/fullscreen) and use the classic main-screen renderer. The conversation stays in your terminal's native scrollback so `Cmd+f` and tmux copy mode work as usual. Takes precedence over `CLAUDE_CODE_NO_FLICKER` and the [`tui`](/docs/en/settings-reference#tui) setting. You can also switch with `/tui default`. Does not apply to background sessions opened from [agent view](/docs/en/agent-view), which always use fullscreen rendering |
| `CLAUDE_CODE_DISABLE_ARTIFACT` | Set to `1` to turn off the [Artifact](/docs/en/artifacts) tool, which publishes session output as a private web page on claude.ai. Once you set it, no settings file turns the tool back on. To turn the tool off from a settings file instead, set [`enableArtifact`](/docs/en/settings-reference#enableartifact) to `false`; the deprecated [`disableArtifact`](/docs/en/settings-reference#disableartifact) key also turns it off |
| `CLAUDE_CODE_DISABLE_ATTACHMENTS` | Set to `1` to disable attachment processing. File mentions with `@` syntax are sent as plain text instead of being expanded into file content. Ignored in [project and local settings](/docs/en/settings-reference#variables-claude-code-ignores-in-env) |
| `CLAUDE_CODE_DISABLE_AUTH_REFRESH_LOCK` | Set to `1` to make a Claude Code process run its [`gcpAuthRefresh`](/docs/en/settings-reference#gcpauthrefresh) or [`awsAuthRefresh`](/docs/en/settings-reference#awsauthrefresh) command itself instead of waiting while another process runs it. Requires Claude Code v2.1.286 or later |
| `CLAUDE_CODE_DISABLE_AUTO_MEMORY` | Set to `1` to disable [auto memory](/docs/en/memory#auto-memory). Set to `0` to force auto memory on even when [`autoMemoryEnabled: false`](/docs/en/settings-reference#automemoryenabled) would otherwise disable it. When disabled, Claude does not create or load auto memory files |
| `CLAUDE_CODE_DISABLE_BACKGROUND_TASKS` | Set to `1` to remove the `run_in_background` parameter from the Bash, PowerShell, and subagent tools and to turn off the Ctrl+B shortcut and background runs of [forked skills](/docs/en/skills#run-skills-in-a-subagent). Claude Code then also stops moving subagents, long MCP tool calls, and timed-out shell commands to the background automatically. [MCP tasks](/docs/en/mcp#make-claude-wait-for-the-result-of-an-mcp-task) and the [Monitor tool](/docs/en/tools-reference#monitor-tool) still run in the background. To turn off [background sessions](/docs/en/agent-view#turn-off-agent-view) too, set `CLAUDE_CODE_DISABLE_AGENT_VIEW` to `1` |
| `CLAUDE_CODE_DISABLE_BEDROCK_CONTENT_TYPE_DEFAULT` | Set to `1` to stop Claude Code from treating an [Amazon Bedrock](/docs/en/amazon-bedrock) streaming response with a missing or empty `Content-Type` header as Amazon Bedrock's binary event stream. By default, Claude Code assumes a gateway dropped the header from an otherwise unmodified response, so it decodes the body and streaming keeps working. Set this only for a gateway that also re-emits the stream as server-sent events; Claude Code then reads the header-less body as server-sent events instead. Requires Claude Code v2.1.239 or later |
| `CLAUDE_CODE_DISABLE_BEDROCK_CONTENT_TYPE_GUARD` | Set to `1` to skip the check that an [Amazon Bedrock](/docs/en/amazon-bedrock) streaming response carries the `application/vnd.amazon.eventstream` content-type. Without this variable, when a response carries a different content-type, Claude Code fails the request with an error naming that type, which means a [gateway or proxy is transforming the response](/docs/en/amazon-bedrock#streaming-errors-behind-a-gateway-or-proxy). Configure the gateway to forward the `Content-Type` header and body unmodified rather than setting this variable. Requires Claude Code v2.1.208 or later |
| `CLAUDE_CODE_DISABLE_BG_EXIT_HANDOFF` | Set to `1` to stop the background shell commands started by a [background session's](/docs/en/agent-view) process when the [supervisor](/docs/en/agent-view#the-supervisor-process) stops, restarts, or updates that process. By default, the commands carry over to the session's next process. Backgrounding a session with `←` or [`/background`](/docs/en/agent-view#from-inside-a-session) still carries in-flight background work over. Requires Claude Code v2.1.196 or later |
| `CLAUDE_CODE_DISABLE_BG_SHELL_PRESSURE_REAP` | Set to `1` to stop Claude Code from terminating [background shell commands](/docs/en/interactive-mode#background-bash-commands) under memory pressure. By default, on macOS and Linux, Claude Code terminates background shells when the operating system reports critical memory pressure and the session has been idle for 30 minutes with no turn or subagent running. Windows has no memory-pressure signal, so this variable has no effect there. Requires Claude Code v2.1.193 or later |
| `CLAUDE_CODE_DISABLE_BG_STABLE_PATH` | On macOS with the native installer, set to `1` to run each [background session's](/docs/en/agent-view) host process from the installed binary, not `~/.local/share/claude/ClaudeCode.app`. macOS may then ask again for permissions such as [folder access](/docs/en/agent-view#background-sessions-can’t-read-desktop-documents-or-downloads-on-macos), including after each update. Set it in the [`env` block](#in-settings-files) of user settings, a managed settings file, or an MDM policy, not your shell. Requires Claude Code v2.1.295 or later |
| `CLAUDE_CODE_DISABLE_BUNDLED_SKILLS` | Set to `1` to remove [bundled skills](/docs/en/skills#bundled-skills) and [bundled workflows](/docs/en/workflows#bundled-workflows). Built-in commands like `/init` stay typable but are hidden from the model. `/doctor` stays typable like the built-in commands; hide it with `DISABLE_DOCTOR_COMMAND` instead. Skills from installed plugins, `.claude/skills/`, and `.claude/commands/` are unaffected. Equivalent to the [`disableBundledSkills`](/docs/en/settings-reference#disablebundledskills) setting |
| `CLAUDE_CODE_DISABLE_CFC_PROMPT` | For hosts that embed Claude Code and supply their own browser guidance. Set to `1` to keep the [Claude in Chrome](/docs/en/chrome) browser tools available while omitting the Chrome section of the system prompt and the `/claude-in-chrome` [bundled skill](/docs/en/skills#bundled-skills). In VS Code, the extension at v2.1.314 or later also leaves the Claude in Chrome instructions out of a session's messages. Requires Claude Code v2.1.257 or later |
| `CLAUDE_CODE_DISABLE_CLAUDE_MDS` | Set to `1` to prevent loading any CLAUDE.md memory files into context, including user, project, and auto memory files |
| `CLAUDE_CODE_DISABLE_CRON` | Set to `1` to disable [session-scoped scheduled tasks](/docs/en/scheduled-tasks#disable-scheduled-tasks). The `/loop` skill and `CronCreate` become unavailable and any already-scheduled tasks stop firing, including tasks that are already running mid-session |
| `CLAUDE_CODE_DISABLE_DANGEROUS_RM_TIMEOUT` | Set to `1` to turn off the `auto` and `bypassPermissions` [time limit and denials](/docs/en/permission-modes#time-limits-and-denials-in-auto-and-bypasspermissions-modes) on critical-path removals. These removals then go to the classifier in `auto` mode, and get an untimed prompt in `bypassPermissions` mode wherever Claude Code can show one. Set it in the environment that launches Claude Code, since Claude Code ignores a copy delivered through a settings `env` block. Requires Claude Code v2.1.281 or later |
| `CLAUDE_CODE_DISABLE_DEFERRED_TOOL_RESUME` | Set to `1` to skip a [deferred tool call](/docs/en/hooks#defer-a-tool-call-for-later) when you resume or continue with `-p`. Claude can still repeat the call. Ignored in a settings `env` block. Requires Claude Code v2.1.328 or later |
| `CLAUDE_CODE_DISABLE_EARLY_KEY_GUARD` | When a [mod](/docs/en/plugins/mods/overview)'s pane fills the terminal, a prompt that asks you a question over it ignores most keys until you pause typing, except in [screen reader mode](/docs/en/accessibility). Set to `1` to turn off that wait. Ignored in [project and local settings](/docs/en/settings-reference#variables-claude-code-ignores-in-env). Requires Claude Code v2.1.334 or later |
| `CLAUDE_CODE_DISABLE_EXPERIMENTAL_BETAS` | Set to `1` to strip pre-release `anthropic-beta` request headers, the body fields that pair with them, and beta tool-schema fields such as `defer_loading` and `eager_input_streaming` from API requests. Use this when a proxy gateway rejects requests with an `Unexpected value(s)` error for the `anthropic-beta` header or an `Extra inputs are not permitted` error. [Disable pre-release capabilities](/docs/en/llm-gateway-protocol#disable-pre-release-capabilities) lists what the variable removes, including [MCP tool search](/docs/en/mcp#scale-with-mcp-tool-search), and what Claude Code keeps sending |
| `CLAUDE_CODE_DISABLE_EXPLORE_PLAN_AGENTS` | Set to `1` to disable the built-in [Explore and Plan subagents](/docs/en/sub-agents#built-in-subagents). Claude explores with its search tools or the general-purpose subagent instead. To remove every built-in subagent type in the Agent SDK or non-interactive mode, use `CLAUDE_AGENT_SDK_DISABLE_BUILTIN_AGENTS` instead. Requires Claude Code v2.1.198 or later |
| `CLAUDE_CODE_DISABLE_FAST_MODE` | Set to `1` to disable [fast mode](/docs/en/fast-mode) |
| `CLAUDE_CODE_DISABLE_FEATURE_FLAGS` | Set to `1` to turn off feature-flag fetching. Requires Claude Code v2.1.319 or later. With this variable set, [Remote Control](/docs/en/remote-control#requirements) and the other [features that need feature-flag fetching](#features-that-need-feature-flag-fetching) are unavailable. Telemetry event logging stays on unless `DISABLE_TELEMETRY` is also set. The older name, `DISABLE_GROWTHBOOK`, still works, and it is the only one that v2.1.124 through v2.1.318 read |
| `CLAUDE_CODE_DISABLE_FEEDBACK_SURVEY` | Set to `1` to disable the "How is Claude doing?" session quality surveys. Surveys are also disabled when `DISABLE_TELEMETRY`, `DO_NOT_TRACK`, or `CLAUDE_CODE_DISABLE_NONESSENTIAL_TRAFFIC` is set, unless `CLAUDE_CODE_ENABLE_FEEDBACK_SURVEY_FOR_OTEL` opts back in. To set a sample rate instead of disabling outright, use the [`feedbackSurveyRate`](/docs/en/settings-reference#feedbacksurveyrate) setting. See [Session quality surveys](/docs/en/data-usage#session-quality-surveys) |
| `CLAUDE_CODE_DISABLE_FILE_CHECKPOINTING` | Set to `1` to disable file [checkpointing](/docs/en/checkpointing). The `/rewind` command will not be able to restore code changes. Overrides the [`fileCheckpointingEnabled`](/docs/en/settings-reference#filecheckpointingenabled) setting |
| `CLAUDE_CODE_DISABLE_FILE_MENTIONS` | Set to `1` to stop Claude Code from expanding [`@` mentions](/docs/en/common-workflows#reference-files-and-directories) of files and directories. Claude instead gets the mentioned paths with a note to read them using its file tools. Ignored in [project and local settings](/docs/en/settings-reference#variables-claude-code-ignores-in-env). Requires Claude Code v2.1.299 or later |
| `CLAUDE_CODE_DISABLE_GIT_INSTRUCTIONS` | Set to `1` to remove built-in commit and PR workflow instructions and the git status snapshot from Claude's context. Useful when using your own git workflow skills. Takes precedence over the [`includeGitInstructions`](/docs/en/settings-reference#includegitinstructions) setting when set |
| `CLAUDE_CODE_DISABLE_INLINE_SHELL_RM_PROMPT` | Set to `1` to stop Claude Code from reading scripts passed to a shell with `-c`, such as `bash -c 'rm -rf ~'`, for [critical-path](/docs/en/permission-modes#removals-inside-nested-commands-and-inline-scripts) removals. Claude Code still checks the shell variable and positional parameter targets in those scripts, and the other critical-path checks keep running. Set it in the environment that launches Claude Code, since Claude Code ignores a copy delivered through a settings `env` block. Requires Claude Code v2.1.288 or later |
| `CLAUDE_CODE_DISABLE_IN_PROCESS_SHELL_READS` | Set to `1` to run [read-only Bash commands on Windows](/docs/en/tools-reference#read-only-commands-on-windows) in Git Bash rather than inside Claude Code. Requires Claude Code v2.1.333 or later |
| `CLAUDE_CODE_DISABLE_LEGACY_MODEL_REMAP` | Set to `1` to prevent automatic remapping of Opus 4 and Opus 4.1 to the current Opus version on the Anthropic API. The remap doesn't run on Amazon Bedrock, Google Cloud's Agent Platform, or Microsoft Foundry |
| `CLAUDE_CODE_DISABLE_LOOPED_CROSS_CERT_DROP` | Set to `1` to stop Claude Code from dropping [system store](/docs/en/network-config#ca-certificate-store) cross-certificates that certify each other in a loop, for a server whose private CA needs one of them. Requires Claude Code v2.1.316 or later |
| `CLAUDE_CODE_DISABLE_MCP_TASK_BACKGROUND` | Set to `1` so that Claude waits for the result of an [MCP task](/docs/en/mcp#make-claude-wait-for-the-result-of-an-mcp-task) in an interactive terminal session. While [automatic backgrounding](/docs/en/mcp#automatic-backgrounding-of-long-tool-calls) is on, it still moves the call to the background after two minutes by default. Requires Claude Code v2.1.304 or later |
| `CLAUDE_CODE_DISABLE_MODEL_ACCESS_FALLBACK` | Set to `1` to stop Claude Code from switching to a model that it picks when your provider [refuses the session's model](/docs/en/model-config#when-a-model-is-not-available-to-your-account). Claude Code still falls back during the [startup model checks](/docs/en/amazon-bedrock#startup-model-checks) on Amazon Bedrock and Google Cloud's Agent Platform. Requires Claude Code v2.1.285 or later |
| `CLAUDE_CODE_DISABLE_MOUNTED_DRIVE_RM_PROMPT` | Set to `1` to turn off the [mounted drive prompt](/docs/en/permission-modes#the-mounted-drive-prompt) for paths such as `/Volumes/USB`. [Set it in the environment that launches Claude Code](#set-variables-in-your-shell), because Claude Code [ignores it in a settings `env` block](/docs/en/settings-reference#variables-claude-code-ignores-in-env). Requires Claude Code v2.1.304 or later |
| `CLAUDE_CODE_DISABLE_MOUSE` | Set to `1` to disable mouse tracking in [fullscreen rendering](/docs/en/fullscreen). Keyboard scrolling with `PgUp` and `PgDn` still works. Use this to keep your terminal's native copy-on-select behavior |
| `CLAUDE_CODE_DISABLE_MOUSE_CLICKS` | Set to `1` to disable click, drag, and hover handling in [fullscreen rendering](/docs/en/fullscreen) while keeping mouse-wheel scrolling. Use this when you want wheel scroll to work inside Claude Code but don't want clicks to position the cursor, expand tool output, or open links. `CLAUDE_CODE_DISABLE_MOUSE` takes precedence when both are set. Requires Claude Code v2.1.195 or later |
| `CLAUDE_CODE_DISABLE_MTLS_RELOAD_ON_STALE_CONNECTION` | Set to `1` to stop Claude Code from re-reading the [mTLS client certificate and key](/docs/en/network-config#mtls-authentication) when an API request fails with a connection-level error, such as a connection reset or a TLS handshake error. With the reload disabled, Claude Code loads rotated files only when it next applies settings or at the next startup. Requires Claude Code v2.1.232 or later |
| `CLAUDE_CODE_DISABLE_NESTED_SESSION_ID` | Set to `1` in a [self-hosted runner's](/docs/en/self-hosted-environments) environment so that a `claude -p` run started inside a session uses that session's ID and transcript instead of its own. Requires Claude Code v2.1.317 or later |
| `CLAUDE_CODE_DISABLE_NONESSENTIAL_TRAFFIC` | Set to any non-empty value, such as `1`, to disable nonessential network traffic: auto-updates, telemetry, error reporting, the `/feedback` command, [Claude-drafted feedback](/docs/en/tools-reference#sendfeedback-tool-behavior), release notes, the [PR and MR status badge](/docs/en/interactive-mode#pr-review-status) checks, and availability checks such as the [fast mode](/docs/en/fast-mode#use-fast-mode-behind-proxies-and-llm-gateways) check. It also stops the [background runs of plugin `command` sources](/docs/en/plugins/loading#when-a-command-source-re-runs), which are local commands rather than network traffic, because they can trigger dependency installs. **Setting it to `0` or `false` still disables this traffic**, unlike most on/off variables; unset the variable to allow it again. Also disables feature-flag fetching, which makes [Remote Control](/docs/en/remote-control#requirements) and the other [features that need feature-flag fetching](#features-that-need-feature-flag-fetching) unavailable. Official plugin marketplace auto-install isn't covered; disable it with `CLAUDE_CODE_DISABLE_OFFICIAL_MARKETPLACE_AUTOINSTALL`. Doesn't affect [gateway model discovery](/docs/en/llm-gateway-connect#add-gateway-models-to-the-model-picker), which has its own opt-in |
| `CLAUDE_CODE_DISABLE_NONSTREAMING_FALLBACK` | Set to `1` to disable the non-streaming fallback when a streaming request fails mid-stream. Useful when a proxy or gateway causes the fallback to produce duplicate tool execution |
| `CLAUDE_CODE_DISABLE_NOTIFICATION_PRESENCE_CHECK` | Set to `1` to keep receiving the `PushNotification` tool's desktop notification while you are typing in or focused on the terminal. Anthropic's servers can still suppress the tool's [mobile push](/docs/en/remote-control#mobile-push-notifications) when they detect that you are active. Requires Claude Code v2.1.193 or later |
| `CLAUDE_CODE_DISABLE_OFFICIAL_MARKETPLACE_AUTOINSTALL` | Set to `1` to disable automatic registration of the official plugin marketplace. If an interactive session skipped the registration because the variable was set, Claude Code doesn't retry that step after you unset the variable. Run `claude plugin marketplace add anthropics/claude-plugins-official` to register the marketplace at any time |
| `CLAUDE_CODE_DISABLE_PERMISSION_PROMPT_NOTIFY_HOOKS` | Set to `1` to stop Claude Code from running your [`Notification` hooks for unanswered permission requests](/docs/en/hooks#notification) in sessions where Claude Code sends them to the Agent SDK's `canUseTool` callback, which is how Claude Desktop and the VS Code extension host Claude Code. Has no effect in terminal sessions. Requires Claude Code v2.1.233 or later |
| `CLAUDE_CODE_DISABLE_POLICY_SKILLS` | Set to `1` to skip loading skills from the system-wide managed skills directory. Useful for container or CI sessions that should not load operator-provisioned skills |
| `CLAUDE_CODE_DISABLE_POWERSHELL_CMD_RM_DENY` | Set to `1` to turn off the [PowerShell tool](/docs/en/tools-reference#powershell-tool) check that denies the `cmd` built-ins `rd`, `rmdir`, `del`, and `erase` on a [system path](/docs/en/permission-modes#remove-item-in-powershell), such as a drive root or your home directory. Claude Code ignores this variable in a settings file's `env` block. Requires Claude Code v2.1.283 or later |
| `CLAUDE_CODE_DISABLE_PROXY_SCHEME_REPAIR` | Set to `1` to have Claude Code stop at startup on a plain `host:port` in `HTTPS_PROXY` or `https_proxy` even when it starts with no terminal. Claude Code ignores it in project and local settings. Requires Claude Code v2.1.327 or later |
| `CLAUDE_CODE_DISABLE_REFUSAL_FALLBACK` | Set to `1` to turn off the [automatic model switch when a safety classifier flags a request](/docs/en/model-config#automatic-model-fallback), the behavior the [`switchModelsOnFlag`](/docs/en/settings-reference#switchmodelsonflag) setting controls |
| `CLAUDE_CODE_DISABLE_REPLAYED_THINKING_PROBE` | Except on a direct connection to the Claude API, Claude Code can [retry a request twice](/docs/en/llm-gateway-protocol#retry-unchanged-then-without-earlier-thinking) after a `400` or `422` that it doesn't recognize. The first retry is unchanged, and the second omits the thinking blocks from earlier turns. Set to `1` to turn off both retries. Requires Claude Code v2.1.334 or later |
| `CLAUDE_CODE_DISABLE_RESPONSE_COMPRESSION` | Set to `1` to request uncompressed model responses if your [proxy](/docs/en/network-config#proxy-configuration) leaves compressed ones unfinished. Not recommended for self-hosted runners or Remote Control. Ignored in project and local settings. Requires Claude Code v2.1.331 or later |
| `CLAUDE_CODE_DISABLE_SHELL_HEAD_START` | Set to `1` to turn off the head start that can run your shell startup files while Claude writes the session's first Bash command, before that command's permission prompt. On Windows, the variable also turns off PowerShell's early start. Requires Claude Code v2.1.327 or later |
| `CLAUDE_CODE_DISABLE_SHIP` | Set to `1` to turn off [`/ship` and `/steward`](/docs/en/ship-command#turn-off-%2Fship-and-%2Fsteward-for-your-organization). Requires Claude Code v2.1.331 or later |
| `CLAUDE_CODE_DISABLE_STREAM_DAMAGE_CHECK` | Set to `1` to turn off the check that [fails a streamed response](/docs/en/errors#the-response-above-may-be-incomplete) when a stream event's name is damaged or missing. With the check off, a tool call can run on incomplete input. Requires Claude Code v2.1.337 or later |
| `CLAUDE_CODE_DISABLE_STRUCTURED_OUTPUTS` | Set to `1` to stop Claude Code from sending the structured-output `output_config.format` field and the `anthropic-beta` value that pairs with it, for an [LLM gateway](/docs/en/llm-gateway-protocol#feature-pass-through) whose upstream rejects them. This leaves on the other pre-release capabilities that [`CLAUDE_CODE_DISABLE_EXPERIMENTAL_BETAS`](/docs/en/llm-gateway-protocol#disable-pre-release-capabilities) turns off. Requires Claude Code v2.1.288 or later |
| `CLAUDE_CODE_DISABLE_SUBSTITUTION_RM_PROMPT` | Set to `1` to turn off the [critical-path](/docs/en/permission-modes#critical-paths) check for a recursive `rm` whose target is entirely the output of a command substitution, such as `rm -rf "$(cat target.txt)"`. The other critical-path checks keep running. Set it in the environment that launches Claude Code, since Claude Code ignores a copy delivered through a settings `env` block. Requires Claude Code v2.1.281 or later |
| `CLAUDE_CODE_DISABLE_TERMINAL_TITLE` | Set to `1` to disable automatic terminal title updates based on conversation context. This also skips the background small/fast-model request that [generates a session title](/docs/en/sessions#name-your-sessions), and turns off [status reports to your terminal](/docs/en/terminal-config#see-session-status-in-your-terminal) |
| `CLAUDE_CODE_DISABLE_THINKING` | Set to `1` to omit the `thinking` parameter from the API requests for the main conversation's turns, subagent turns, and the compaction summary. This is a compatibility option for proxies and gateways that reject the parameter. On models that think by default, the model may still think. To explicitly disable [extended thinking](https://platform.claude.com/docs/en/build-with-claude/extended-thinking) on the Anthropic API, use `MAX_THINKING_TOKENS=0` instead. See [where you can't turn thinking off](/docs/en/model-config#where-you-cant-turn-thinking-off) |
| `CLAUDE_CODE_DISABLE_ULTRAREVIEW_TRUST_CHECK` | Set to `1` so [`claude ultrareview`](/docs/en/ultrareview#trust-the-folder-before-the-review-runs) doesn't exit with `Error: Workspace not trusted` when run without a terminal or with `CI=true`. `claude ultrareview` still asks when it can. From v2.1.314, the variable also skips the trust check in `/ultrareview` and `/code-review ultra`. Set it in the launch environment, not a settings `env` block, and only where every review starts in a folder you trust. Requires Claude Code v2.1.309 or later |
| `CLAUDE_CODE_DISABLE_ULTRATHINK` | Set to `1` to turn the [`ultrathink`](/docs/en/model-config#use-ultrathink-for-one-off-deep-reasoning) keyword off. Requires Claude Code v2.1.316 or later |
| `CLAUDE_CODE_DISABLE_UNCHECKED_ACTIONS_ERROR` | Set to `1` to keep a `success` result's `is_error` field false when a `claude -p` or Agent SDK run finishes after [auto mode](/docs/en/permission-modes#eliminate-prompts-with-auto-mode) [couldn't check an action](/docs/en/agent-sdk/typescript#sdkpermissiondenial). With text or JSON output, `claude -p` can still exit with code 1 if auto mode's safety check doesn't run for the session. Claude Code reads the variable from the launch environment only. Requires Claude Code v2.1.337 or later |
| `CLAUDE_CODE_DISABLE_UNKNOWN_MODEL_WINDOW_ENFORCEMENT` | Set to `1` to skip proactive [auto-compaction](/docs/en/costs#reduce-token-usage) when Claude Code doesn't recognize the model ID, such as an [LLM gateway](/docs/en/llm-gateway) alias. Without this variable, Claude Code compacts at the context window it assumes for the ID. `CLAUDE_CODE_MAX_CONTEXT_TOKENS` can correct the assumed window instead; see [Correct the window for a gateway or custom model ID](/docs/en/model-config#correct-the-window-for-a-gateway-or-custom-model-id) for when each variable applies. Requires Claude Code v2.1.223 or later |
| `CLAUDE_CODE_DISABLE_VIRTUAL_SCROLL` | Set to `1` to disable virtual scrolling in [fullscreen rendering](/docs/en/fullscreen) and render every message in the transcript. Use this if scrolling in fullscreen mode shows blank regions where messages should appear |
| `CLAUDE_CODE_DISABLE_WEB_FETCH` | Set to `1` to turn off the [WebFetch](/docs/en/tools-reference#webfetch-tool-behavior) tool. The [WebSearch](/docs/en/tools-reference#websearch-tool-behavior) tool stays available. Requires Claude Code v2.1.285 or later |
| `CLAUDE_CODE_DISABLE_WINDOWS_SHELL_LAUNCHER` | Set to `1` to start [PowerShell tool](/docs/en/tools-reference#powershell-tool) commands on Windows directly instead of through the `cmd.exe` launcher. By default, the launcher lets a PowerShell command [running in the background](/docs/en/tools-reference#background-commands) [carry over to the session's next process](/docs/en/agent-view#the-supervisor-process), such as when you [background the session](/docs/en/agent-view#from-inside-a-session). If you set the variable, a backgrounded PowerShell command stops when the session's process exits. Bash commands aren't affected. Requires Claude Code v2.1.269 or later |
| `CLAUDE_CODE_DISABLE_WORKFLOWS` | Set to `1` to disable [workflows](/docs/en/workflows#turn-workflows-off). Equivalent to the [`disableWorkflows`](/docs/en/settings-reference#disableworkflows) setting |
| `CLAUDE_CODE_DROP_UNAVAILABLE_DEFERRED_TOOL` | Set to `1` to drop a [deferred tool call](/docs/en/hooks#resume-when-a-deferred-tool-is-unavailable) whose tool isn't available when you resume with `-p`. Without this variable, the call stays pending and a prompt you send doesn't reach Claude. Requires Claude Code v2.1.319 or later |
| `CLAUDE_CODE_EFFORT_LEVEL` | Set the effort level for supported models. Values: `low`, `medium`, `high`, `xhigh`, or `max`. Available levels depend on the model. Takes precedence over `--effort`, `/effort`, and the `modelSettings` and `effortLevel` settings. A [`maxEffortLevel`](/docs/en/settings-reference#maxeffortlevel) cap still applies. Set it to `auto` or `unset` to have Claude Code [send no effort level](/docs/en/model-config#send-no-effort-level), so that the API applies its own default for the model. See [Adjust effort level](/docs/en/model-config#adjust-effort-level) |
| `CLAUDE_CODE_EMIT_SESSION_STATE_EVENTS` | Set to `1` to add [`session_state_changed`](/docs/en/agent-sdk/typescript#sdksessionstatechangedmessage) messages, which carry the session's state, to the message stream. Requires either the [Agent SDK](/docs/en/agent-sdk/overview) or `--print`, `--output-format stream-json`, and `--verbose` |
| `CLAUDE_CODE_EMIT_STARTUP_TIMING` | Set to `1` to add a `startup_timing` object with per-phase startup durations to the first `init` message. Requires either the [Agent SDK](/docs/en/agent-sdk/overview) or `--print`, `--output-format stream-json`, and `--verbose`. Requires Claude Code v2.1.274 or later |
| `CLAUDE_CODE_ENABLE_AUTO_MODE` | Accepted for compatibility with older releases and has no effect. Auto mode is available by default on every provider, including Amazon Bedrock, Google Cloud's Agent Platform, Microsoft Foundry, and signed-in [Claude apps gateway](/docs/en/claude-apps-gateway) sessions. In v2.1.158 through v2.1.206, setting this to `1` was required to make [auto mode](/docs/en/permission-modes#eliminate-prompts-with-auto-mode) available on those providers |
| `CLAUDE_CODE_ENABLE_AWAY_SUMMARY` | Override [session recap](/docs/en/interactive-mode#session-recap) availability. Set to `0` to force recaps off regardless of the `/config` toggle. Set to `1` to force recaps on when [`awaySummaryEnabled`](/docs/en/settings-reference#awaysummaryenabled) is `false`. Takes precedence over the setting and `/config` toggle |
| `CLAUDE_CODE_ENABLE_BACKGROUND_PLUGIN_REFRESH` | Set to `1` to refresh plugin state at turn boundaries in [non-interactive mode](/docs/en/headless) after a background install completes. Off by default because the refresh changes the system prompt mid-session, which invalidates [prompt caching](/docs/en/prompt-caching) for that turn |
| `CLAUDE_CODE_ENABLE_CFC` | Set to `1` to start a CLI session with [Chrome integration](/docs/en/chrome) on, or `0` to start with it off. Takes precedence over the [`claudeInChromeDefaultEnabled`](/docs/en/settings-reference#claudeinchromedefaultenabled) setting. The `--chrome` and `--no-chrome` flags take precedence over both. Claude Code [ignores `1` in project and local settings](/docs/en/chrome#project-settings-can’t-turn-on-chrome) |
| `CLAUDE_CODE_ENABLE_DEPRECATED_ADVISOR` | Set to `1` in your shell, user settings, or managed settings to keep using the deprecated [advisor tool](/docs/en/advisor) after it turns off. Ignored in [project and local settings](/docs/en/settings-reference#variables-claude-code-ignores-in-env). Requires Claude Code v2.1.353 or later |
| `CLAUDE_CODE_ENABLE_FEEDBACK_SURVEY_FOR_OTEL` | Set to `1` to route the "How is Claude doing?" session quality survey to your own [OpenTelemetry collector](/docs/en/monitoring-usage) when Anthropic-bound nonessential traffic is blocked. Survey ratings are emitted only as OTEL events to your configured collector. No survey data is sent to Anthropic in this mode. Applies when `CLAUDE_CODE_DISABLE_NONESSENTIAL_TRAFFIC`, `DISABLE_TELEMETRY`, or `DO_NOT_TRACK` is set, and has no effect otherwise. `CLAUDE_CODE_DISABLE_FEEDBACK_SURVEY` and the organization product feedback policy take precedence |
| `CLAUDE_CODE_ENABLE_FINE_GRAINED_TOOL_STREAMING` | Controls whether tool inputs stream as Claude generates them. Without streaming, long file writes can look stuck. On by default on the Anthropic API with v2.1.361 or later, and for some models on Amazon Bedrock and Google Cloud's Agent Platform. Set to `0` to opt out. Off by default when an `ANTHROPIC_*BASE_URL` variable points at a [gateway](/docs/en/llm-gateway) or proxy. Set to `1` to turn it on there for new conversations |
| `CLAUDE_CODE_ENABLE_GATEWAY_MODEL_DISCOVERY` | Set to `1` to populate the `/model` picker from your gateway's `/v1/models` endpoint when `ANTHROPIC_BASE_URL` points at an Anthropic-compatible gateway. [Off by default](/docs/en/llm-gateway-protocol#model-discovery). Discovered models are still filtered by an [`availableModels`](/docs/en/settings-reference#availablemodels) allowlist the session receives. Deliver the list through [MDM or a managed settings file](/docs/en/managed-settings#delivery-mechanisms). If you use server-managed settings, which [can take precedence](/docs/en/server-managed-settings#settings-precedence), set the list there too, after you check [where it applies](/docs/en/model-config#surface-coverage) |
| `CLAUDE_CODE_ENABLE_OPUS_4_7_FAST_MODE` | Removed in v2.1.142, when the [fast mode](/docs/en/fast-mode) default moved from Opus 4.6 to Opus 4.7 |
| `CLAUDE_CODE_ENABLE_PROMPT_SUGGESTION` | Set to `false` to turn off prompt suggestions, the grayed-out predictions that appear in your prompt input. Takes precedence over the [`promptSuggestionEnabled`](/docs/en/settings-reference#promptsuggestionenabled) setting, which is what the **Prompt suggestions** toggle in `/config` writes. Claude Code also [pauses suggestions while your account is close to or at its usage limit](/docs/en/interactive-mode#when-claude-code-skips-suggestions). Set to `true` to keep that pause from applying until you reach the limit. See [Prompt suggestions](/docs/en/interactive-mode#prompt-suggestions) |
| `CLAUDE_CODE_ENABLE_SHARE_BUNDLE` | Set to `1` to make [`/share`](/docs/en/commands#all-commands) save its report and the whole session transcript to a [local archive under `~/.claude/feedback-bundles/`](/docs/en/data-usage#telemetry-services) instead of sending the report to Anthropic. If your organization's policy turns off `/share`, you can't turn it back on with this variable. Requires Claude Code v2.1.299 or later |
| `CLAUDE_CODE_ENABLE_TASKS` | Selects which task-tracking tools Claude Code provides in [sessions that have them](/docs/en/tools-reference#task-tool-availability). By default, Claude Code provides the Task tools `TaskCreate`, `TaskUpdate`, `TaskGet`, and `TaskList`. Set to `0` to get the legacy `TodoWrite` tool instead. See [Task list](/docs/en/interactive-mode#task-list) |
| `CLAUDE_CODE_ENABLE_TELEMETRY` | Set to `1` to enable OpenTelemetry data collection for metrics and logging. Required before configuring OTel exporters. Set it in your shell, user settings, or managed settings. Ignored in [project and local settings](/docs/en/settings-reference#variables-claude-code-ignores-in-env). See [Monitoring](/docs/en/monitoring-usage) |
| `CLAUDE_CODE_ENABLE_TODO_TOOLS` | Set to `1` to get the task-tracking tools on every model. Without it, Claude Code provides them by default only on the models listed under [Task tool availability](/docs/en/tools-reference#task-tool-availability). `CLAUDE_CODE_ENABLE_TASKS` still selects the Task tools or `TodoWrite`. Requires Claude Code v2.1.233 or later |
| `CLAUDE_CODE_EVEN_MORE_DANGEROUSLY_SKIP_PERMISSIONS` | Set to `1` to [run dangerous `rm` commands with no prompt](/docs/en/permission-modes#turn-off-the-critical-path-removal-prompt-in-bypasspermissions-mode) in `bypassPermissions` mode, which removes a safety prompt for destructive deletes. See [when that prompt stays on](/docs/en/permission-modes#why-the-critical-path-removal-prompt-stays-on). [Set it in the environment that launches Claude Code](#set-variables-in-your-shell), because Claude Code [ignores it in a settings `env` block](/docs/en/settings-reference#variables-claude-code-ignores-in-env). Requires Claude Code v2.1.311 or later |
| `CLAUDE_CODE_EXIT_AFTER_STOP_DELAY` | Time in milliseconds to wait after the query loop becomes idle before automatically exiting. Useful for automated workflows and scripts using SDK mode |
| `CLAUDE_CODE_EXPERIMENTAL_AGENT_TEAMS` | Set to `1` to enable [agent teams](/docs/en/agent-teams). Agent teams are experimental and disabled by default |
| `CLAUDE_CODE_EXPERIMENTAL_CODE_MODE` | Set to `1` to start sessions in [Code Mode](/docs/en/code-mode), an experimental feature. Set to `0` to keep it off, or in managed settings to [block it for an organization](/docs/en/code-mode#block-code-mode-for-your-organization). The variable [doesn't count in every settings file](/docs/en/settings-reference#variables-claude-code-ignores-in-env). See the [version and account requirements](/docs/en/code-mode#requirements) |
| `CLAUDE_CODE_EXPERIMENTAL_MCP_EVENTS` | Set to `1` to turn on [MCP events](/docs/en/mcp#mcp-events). Ignored in [project and local settings](/docs/en/settings-reference#variables-claude-code-ignores-in-env). Requires Claude Code v2.1.345 or later |
| `CLAUDE_CODE_EXTRA_BODY` | JSON object to merge into the top level of model request bodies except on some requests outside the conversation, such as `/model` checks. Useful for passing provider-specific parameters that Claude Code doesn't expose directly |
| `CLAUDE_CODE_FILE_READ_MAX_OUTPUT_TOKENS` | Override the default token limit for [file reads](/docs/en/tools-reference#large-files), which is at least 25,000 tokens. Useful when you need to read larger files in full. A read that Claude makes with the `allow_large` parameter can go past this limit when the context window has room |
| `CLAUDE_CODE_FORCE_SESSION_PERSISTENCE` | Set to `1` to save an interactive session and its prompt history as usual when you start it [inside another Claude Code session](/docs/en/sessions#where-the-session-picker-looks) |
| `CLAUDE_CODE_FORCE_STRIKETHROUGH` | Set to `1` to force strikethrough rendering for `~~text~~` in Claude's responses when your terminal supports it but is not auto-detected, such as over SSH without `TERM_PROGRAM` forwarded. Without this, undetected terminals show the literal `~~` markers instead of rendering the text as strikethrough |
| `CLAUDE_CODE_FORCE_SYNC_OUTPUT` | Set to `1` to force-enable DEC private mode 2026 [synchronized output](https://gist.github.com/christianparpart/d8a62cc1ab659194337d73e399004036) when your terminal supports it but is not auto-detected. Useful for emulators such as Emacs `eat` that implement BSU/ESU but do not reply to the capability probe. Has no effect under tmux. Unlike `CLAUDE_CODE_NO_FLICKER`, which switches to [fullscreen rendering](/docs/en/fullscreen), this doesn't change the renderer |
| `CLAUDE_CODE_FORCE_TERMINAL_IMAGES` | Set to `1` to draw [mod `Image` elements](/docs/en/plugins/mods/interface#build-a-tree-from-elements) as pictures when your terminal draws kitty graphics protocol images with Unicode placeholders and you still see an `Image`'s dimmed `alt` text. See [which terminals draw an `Image` and where not to set this variable](/docs/en/plugins/mods/gallery#image-and-client) |
| `CLAUDE_CODE_FORK_SUBAGENT` | Controls fork mode, which is on by default and lets Claude start [forks](/docs/en/sub-agents#fork-the-current-conversation) on its own. Set to `0` to turn fork mode off, for example to [let Claude wait for a subagent](/docs/en/sub-agents#let-claude-wait-for-a-subagent). For versions, see [Turn fork mode off](/docs/en/sub-agents#turn-fork-mode-on-or-off) |
| `CLAUDE_CODE_FORWARD_SUBAGENT_TEXT` | Set to `1` to emit [subagent](/docs/en/sub-agents) text and thinking blocks in `claude -p --output-format stream-json` output, the same behavior as the [`--forward-subagent-text`](/docs/en/cli-reference#cli-flags) flag. Use the variable when a harness invokes `claude` and can't pass the flag itself. Unlike the flag, which exits with an error outside non-interactive mode with stream-json output, the variable is ignored there so that nested invocations keep working when it's set process-wide. Requires Claude Code v2.1.211 or later |
| `CLAUDE_CODE_FULL_SIGN_IN_LINK` | Set to `1` to print the full login URL. Use it when a short login URL shows an error or your script reads values from the URL. Set it in your shell or user settings. Requires Claude Code v2.1.330 or later |
| `CLAUDE_CODE_GATEWAY_HINT_HEADERS` | Set to `1` to send the [gateway hint headers](/docs/en/llm-gateway-protocol#gateway-hint-headers), such as `x-claude-code-request-class` and `x-claude-code-compaction`, on a custom proxy or a third-party provider such as Amazon Bedrock or Claude Platform on AWS. Set to `0` to stop sending them on every connection, including a direct connection to the Anthropic API, where Claude Code sends them by default. Requires Claude Code v2.1.273 or later |
| `CLAUDE_CODE_GATEWAY_MODEL_DISCOVERY_TIMEOUT_MS` | Timeout in milliseconds for the [gateway model discovery](/docs/en/llm-gateway-protocol#model-discovery) request that `CLAUDE_CODE_ENABLE_GATEWAY_MODEL_DISCOVERY` turns on (default: `3000`). Raise it when your gateway needs longer than three seconds to answer `/v1/models` at startup. Takes plain digits only; `0`, negative values, and other spellings keep the default. Requires Claude Code v2.1.269 or later |
| `CLAUDE_CODE_GIT_BASH_PATH` | Windows only: path to the Git Bash executable (`bash.exe`). Use when Git Bash is installed but not in your PATH. If the path doesn't exist or the file isn't named `bash.exe`, `sh.exe`, `bash`, or `sh`, Claude Code ignores the variable and auto-detects Git Bash as if it were unset, logging a warning visible with `--debug`. Before v2.1.219, Claude Code exited at startup when the path didn't exist, and used any existing file as the shell without checking that it was bash or sh. See [Windows setup](/docs/en/setup#set-up-on-windows) |
| `CLAUDE_CODE_GLOB_HIDDEN` | Set to `false` to exclude dotfiles from results when Claude invokes the [Glob tool](/docs/en/tools-reference#glob-tool-behavior). Included by default. Does not affect `@` file autocomplete, `ls`, Grep, or Read |
| `CLAUDE_CODE_GLOB_NO_IGNORE` | Set to `false` to make the [Glob tool](/docs/en/tools-reference#glob-tool-behavior) respect `.gitignore` patterns. By default, Glob returns all matching files including gitignored ones. Does not affect `@` file autocomplete, which has its own [`respectGitignore` setting](/docs/en/settings-reference#respectgitignore) |
| `CLAUDE_CODE_GLOB_TIMEOUT_SECONDS` | Timeout in seconds for [Glob](/docs/en/tools-reference#glob-tool-behavior) and Grep tool searches. Defaults to 20 seconds on most platforms and 60 seconds on WSL |
| `CLAUDE_CODE_GOAL_CHECKIN_MINUTES` | How many minutes background work can keep an active goal waiting before Claude Code [asks Claude to check on it](/docs/en/goal#background-work-defers-evaluation). Default `30`. Set `0` to turn check-ins off. Give whole minutes in plain digits, at most `10080`, which is one week. Claude Code treats any other value as unset and uses the default. Requires Claude Code v2.1.234 or later |
| `CLAUDE_CODE_GOOGLE_CREDENTIAL_HOSTS` | Comma-separated hosts besides Google's that Claude Code accepts in your [Google Cloud credential file](/docs/en/google-vertex-ai#3-configure-gcp-credentials), each as `host` or `host:port`. Add a host only when it's your company's token service. Set it in the environment that starts Claude Code or in [endpoint-managed settings](/docs/en/managed-settings#delivery-mechanisms). Requires Claude Code v2.1.341 or later |
| `CLAUDE_CODE_GZIP_REQUEST_BODIES` | Set to `0` to turn off gzip compression of Claude API, telemetry, and [artifact](/docs/en/artifacts) publish request bodies sent to `api.anthropic.com`. By default, Claude Code compresses large request bodies on direct connections and skips compression when you send requests through a proxy, configure a client certificate, or set `NODE_EXTRA_CA_CERTS`. Use `0` if a [TLS-inspecting proxy](/docs/en/network-config#ca-certificate-store) that Claude Code can't detect mishandles compressed requests |
| `CLAUDE_CODE_HIDE_CWD` | Set to `1` to hide the working directory in the startup logo. Useful for screenshares or recordings where the path exposes your OS username |
| `CLAUDE_CODE_IDE_HOST_OVERRIDE` | Override the host address used to connect to the IDE extension. By default Claude Code auto-detects the correct address, including WSL-to-Windows routing |
| `CLAUDE_CODE_IDE_SKIP_AUTO_INSTALL` | Set to `1` to stop `/ide` from installing the IDE extension. Equivalent to setting [`autoInstallIdeExtension`](/docs/en/settings-reference#autoinstallideextension) to `false`. Claude Code versions before v2.1.318 also install or update the extension when you start `claude` in a VS Code, Cursor, or Devin Desktop terminal. This variable stops that too |
| `CLAUDE_CODE_IDE_SKIP_VALID_CHECK` | Set to `1` to skip validation of IDE lockfile entries during connection. Use when auto-connect fails to find your IDE despite it running |
| `CLAUDE_CODE_IDLE_COMPACT_MIN_TOKENS` | Context size, in tokens, at which [idle compaction](/docs/en/settings-reference#idlecompaction) applies to a conversation (default: `200000`). Accepts a positive whole number, and anything else is ignored. Values below `100000` are raised to `100000`, the lowest threshold. Idle compaction is on by default for conversations that meet its conditions. To turn it off, set `idleCompaction` to `false`. Requires Claude Code v2.1.290 or later |
| `CLAUDE_CODE_IMAGE_THUMBNAILS` | Set to `0` to hide image thumbnails in [fullscreen rendering](/docs/en/fullscreen) in Ghostty and Kitty, or `1` to show them. Requires Claude Code v2.1.346 or later |
| `CLAUDE_CODE_INSTALL_SKIP_PATH` | Set to `1` to stop the [installer](/docs/en/setup#install-claude-code) and `claude install` from adding `~/.local/share/claude/bin` to `PATH` in your shell startup files, or to your user `PATH` on Windows. [Set it in your shell](#set-variables-in-your-shell) before you install. Requires Claude Code v2.1.361 or later |
| `CLAUDE_CODE_LOOP_KEEPALIVE` | Set to `1` to run one extra iteration of an interactive [self-paced `/loop`](/docs/en/scheduled-tasks#stop-a-loop) when its second or later iteration ends with nothing scheduled |
| `CLAUDE_CODE_MAX_CONCURRENT_SUBAGENTS` | How many [subagents](/docs/en/sub-agents#concurrent-subagent-limit) can be running in one session before the Agent tool refuses to spawn another. The default on your machine is 64, or 32 with 4 GB of memory or less. Before v2.1.349, it could be as low as 20. Accepts a positive whole number in plain digits and ignores anything else. Requires Claude Code v2.1.217 or later |
| `CLAUDE_CODE_MAX_CONTEXT_TOKENS` | Override the context window size Claude Code assumes for the active model. How it applies depends on how Claude Code resolves the model ID; see [Correct the window for a gateway or custom model ID](/docs/en/model-config#correct-the-window-for-a-gateway-or-custom-model-id) |
| `CLAUDE_CODE_MAX_MCP_DESCRIPTION_LENGTH` | Maximum length in characters of MCP tool descriptions and MCP server instructions that Claude Code sends to the model. The value you set replaces both [default limits](/docs/en/mcp#for-mcp-server-authors): 4096, and 16384 for the description of a tool that Claude loads through tool search. Accepts a positive whole number in plain digits. Anything else is ignored and the defaults apply. Requires Claude Code v2.1.280 or later |
| `CLAUDE_CODE_MAX_OUTPUT_TOKENS` | Set the maximum number of output tokens for most requests. Defaults and caps vary by model; see [max output tokens](https://platform.claude.com/docs/en/about-claude/models/overview#latest-models-comparison). Claude Code lowers a value above a model's cap to the cap. For a model ID Claude Code [can't resolve to a model it knows](/docs/en/model-config#correct-the-window-for-a-gateway-or-custom-model-id), the default is 32000 and the cap is 128000 |
| `CLAUDE_CODE_MAX_RETRIES` | Override the number of times to retry failed API requests (default: 10). Retrying can stop earlier on `529` overloaded errors. For example, with an API key on an Opus model, it stops at the third `529` and shows [Repeated 529 Overloaded errors](/docs/en/errors#api-error-repeated-529-overloaded-errors). If you set a [fallback model](/docs/en/settings-reference#fallbackmodel), Claude Code switches to that model rather than showing the error. Capped at 15 as of v2.1.186; as of v2.1.199, `CLAUDE_CODE_RETRY_WATCHDOG` raises the default and removes the cap. For unattended sessions that need to wait through longer outages, set `CLAUDE_CODE_RETRY_WATCHDOG` instead |
| `CLAUDE_CODE_MAX_SUBAGENTS_PER_SESSION` | Removed in v2.1.224 and now a no-op. Previously capped the total number of [subagents](/docs/en/sub-agents) Claude could spawn with the Agent tool in one session (default: 200); spawning past the cap failed with `Subagent spawn limit reached`. The [concurrent subagent limit](/docs/en/sub-agents#concurrent-subagent-limit) and the [depth limit](/docs/en/sub-agents#let-subagents-spawn-their-own-subagents) still apply |
| `CLAUDE_CODE_MAX_SUBAGENT_SPAWN_DEPTH` | Number of [subagent layers](/docs/en/sub-agents#let-subagents-spawn-their-own-subagents) allowed below the main conversation (default: 3). At the default, subagents can spawn their own subagents, and a subagent at the third layer can't spawn further; set `1` to turn nesting off. In v2.1.217 through v2.1.218, the default was 1, so a subagent couldn't spawn its own unless you raised the limit; v2.1.219 raised the default to 3. Accepts a positive whole number in plain digits; anything else is ignored, so the limit can be adjusted but not removed. Requires Claude Code v2.1.217 or later |
| `CLAUDE_CODE_MAX_TOOL_USE_CONCURRENCY` | Maximum number of tool calls from one of Claude's replies that run at the same time. When unset, there is no cap. Requires Claude Code v2.1.348 or later |
| `CLAUDE_CODE_MAX_TURNS` | Cap the number of agentic turns when no explicit limit is passed. Equivalent to passing [`--max-turns`](/docs/en/cli-reference#cli-flags), which takes precedence when both are set. A value that is not a positive integer is rejected at startup with an error rather than treated as no cap |
| `CLAUDE_CODE_MAX_WEB_SEARCHES_PER_SESSION` | Cap on [WebSearch](/docs/en/tools-reference#session-search-limit) calls (default: 200). When Claude reaches the cap, further WebSearch calls return a notice telling it to continue with the information it already gathered and say so in its answer. Accepts a positive whole number with no upper bound. Anything else is ignored and the default applies, so the cap can be raised but not turned off. Requires Claude Code v2.1.212 or later |
| `CLAUDE_CODE_MCP_ALLOWLIST_ENV` | Set to `1` to spawn stdio MCP servers with only a safe baseline environment plus the server's configured `env`, instead of inheriting your shell environment |
| `CLAUDE_CODE_MCP_AUTO_BACKGROUND_MS` | Elapsed time in milliseconds before a still-running MCP tool call [moves to a background task](/docs/en/mcp#automatic-backgrounding-of-long-tool-calls) (default: 120000, or 2 minutes). Set to `0` to turn automatic backgrounding off. In an interactive terminal session, `0` also makes Claude wait for [MCP tasks](/docs/en/mcp#make-claude-wait-for-the-result-of-an-mcp-task). Requires Claude Code v2.1.212 or later |
| `CLAUDE_CODE_MCP_STARTUP_WAIT_MS` | How long in milliseconds the first turn of a [non-interactive](/docs/en/headless) session waits for MCP servers that are still connecting, in place of the default [first-turn wait](/docs/en/agent-sdk/mcp#connection-timing). In a [self-hosted environment](/docs/en/self-hosted-environments-configuration#connection-timing), it changes only how long the wait lasts. Some servers keep a wait of their own regardless of the value; [Connection timing](/docs/en/agent-sdk/mcp#connection-timing) lists them. Set to `0` to skip the wait for every other server. Requires Claude Code v2.1.274 or later |
| `CLAUDE_CODE_MCP_TOOL_DISCOVERY` | Set to `1` to tell most MCP servers when [tool search](/docs/en/mcp#scale-with-mcp-tool-search) or [Code Mode](/docs/en/code-mode) is on, with `com.anthropic/tool-search` and `com.anthropic/code-mode` keys in the `_meta` of `tools/list` requests. Set to `0` to omit the keys, which Claude Code can send by default. Ignored in [project and local settings](/docs/en/settings-reference#variables-claude-code-ignores-in-env). Requires Claude Code v2.1.333 or later |
| `CLAUDE_CODE_MCP_TOOL_IDLE_TIMEOUT` | Idle timeout in milliseconds for MCP tool calls. When a stdio, HTTP, SSE, WebSocket, or [claude.ai connector](/docs/en/mcp#use-mcp-servers-from-claude-ai) MCP server sends no response and no progress notification for this long, the tool call aborts with an error instead of waiting for the overall `MCP_TOOL_TIMEOUT`. Overrides the per-transport defaults of 300000 (5 minutes) for network servers and 1800000 (30 minutes) for stdio servers. Set to `0` to disable the idle check. Values below 1000 are raised to one second, and the value is capped at the effective `MCP_TOOL_TIMEOUT`. A per-server `timeout` in `.mcp.json` of at least 1000 raises that server's idle window to at least the `timeout` value. Doesn't apply to IDE servers or SDK in-process servers. Requires Claude Code v2.1.187 or later. Before v2.1.203, stdio servers were exempt from the idle timeout |
| `CLAUDE_CODE_MESSAGING_SOCKET` | Set by Claude Code, not by you: in sessions that bind an [inbox socket](/docs/en/cross-session-messaging#the-sessions-inbox-socket), Claude Code exports that socket's path to hooks and Bash commands when it binds the socket. In a session that starts with messaging on, Claude Code binds the socket before any hook runs. Other sessions on the machine deliver messages to this path. Each session exports its own socket rather than one inherited from a parent, and messages arriving on it go through the session's [inbound controls](/docs/en/cross-session-messaging#control-inbound-messages). Settings `env` blocks can't set it. Requires Claude Code v2.1.224 or later |
| `CLAUDE_CODE_MESSAGING_TOKEN` | In sessions that bind an [inbox socket](/docs/en/cross-session-messaging#the-sessions-inbox-socket), Claude Code exports this token to hooks and Bash commands. A script can send the token when it [posts to the socket](/docs/en/cross-session-messaging#post-to-the-inbox-socket-from-a-script). If you share the token by accident, you can [revoke it](/docs/en/cross-session-messaging#revoke-a-messaging-token-you-shared-by-accident). Settings `env` blocks can't set it. Requires Claude Code v2.1.228 or later |
| `CLAUDE_CODE_NATIVE_CURSOR` | Set to `1` to show the terminal's own cursor at the input caret instead of a drawn block. The cursor respects the terminal's blink, shape, and focus settings. Setting `0` reads the same as leaving the variable unset, so it doesn't bring the drawn block back in a session where the terminal's own cursor is already on |
| `CLAUDE_CODE_NEW_INIT` | Set to `1` to make `/init` run an interactive setup flow. The flow asks which files to generate, including CLAUDE.md, skills, and hooks, before exploring the codebase and writing them |
| `CLAUDE_CODE_NEW_PAINTER` | Set to `0` to use the earlier painting code in the rewritten renderer that `CLAUDE_CODE_NEW_RENDERER` turns on, or `1` to use the rewritten painting code. Requires Claude Code v2.1.341 or later |
| `CLAUDE_CODE_NEW_RENDERER` | Set to `0` to opt out of the rewritten terminal renderer that is rolling out, for example to check whether it causes a display problem. Set to `1` to opt in. Requires Claude Code v2.1.326 or later |
| `CLAUDE_CODE_NEW_VIRTUAL_LIST` | Set to `0` to scroll the conversation in [fullscreen rendering](/docs/en/fullscreen) with the earlier code, or `1` to use the rewritten code. Requires Claude Code v2.1.341 or later |
| `CLAUDE_CODE_NONBLOCKING_STDOUT` | Set to `1` to write terminal output through a second non-blocking file descriptor, so a terminal that stops reading, such as a paused tmux control-mode pane or a stalled SSH connection, can't freeze Claude Code mid-session. Applies on macOS, Linux, and WSL when stdout is a terminal. Requires Claude Code v2.1.261 or later |
| `CLAUDE_CODE_NONSTREAMING_TIMEOUT_RETRIES` | Limit how many times Claude Code re-sends a [non-streaming request](/docs/en/errors#streaming-response-ended-before-any-complete-data-was-received) that times out. With `0`, the request fails on the first timeout. See [Tune retry behavior](/docs/en/errors#tune-retry-behavior) for the timeout. Requires Claude Code v2.1.285 or later |
| `CLAUDE_CODE_NO_FLICKER` | Set to `1` to enable [fullscreen rendering](/docs/en/fullscreen), a research preview that reduces flicker and keeps memory flat in long conversations. Overrides the [`tui`](/docs/en/settings-reference#tui) setting; you can also switch with `/tui fullscreen` |
| `CLAUDE_CODE_OAUTH_REFRESH_TOKEN` | OAuth refresh token for claude.ai authentication. When set, `claude auth login` exchanges this token directly instead of opening a browser. Requires `CLAUDE_CODE_OAUTH_SCOPES`. A refresh token works once, because the exchange replaces it. Ignored in [project and local settings](/docs/en/settings-reference#variables-claude-code-ignores-in-env) |
| `CLAUDE_CODE_OAUTH_SCOPES` | Space-separated OAuth scopes the refresh token was issued with, such as `"user:profile user:inference user:sessions:claude_code"`. Required when `CLAUDE_CODE_OAUTH_REFRESH_TOKEN` is set. Ignored in [project and local settings](/docs/en/settings-reference#variables-claude-code-ignores-in-env) |
| `CLAUDE_CODE_OAUTH_TOKEN` | OAuth access token for claude.ai authentication. Alternative to `/login` for SDK and automated environments. Ignored in [project and local settings](/docs/en/settings-reference#variables-claude-code-ignores-in-env). Takes precedence over keychain-stored credentials. Generate one with [`claude setup-token`](/docs/en/authentication#generate-a-long-lived-token). Unless you run [`/login`](/docs/en/authentication#authentication-precedence), Claude Code uses the token you set for the whole session. To replace an expired token, generate a new one and restart. To run `claude -p` from a subprocess, see [What the subprocess environment scrub removes](#what-the-subprocess-environment-scrub-removes) |
| `CLAUDE_CODE_OPUS_4_6_FAST_MODE_OVERRIDE` | Removed in v2.1.160 and now a no-op. Previously pinned [fast mode](/docs/en/fast-mode) to Claude Opus 4.6 instead of the current default. Opus 4.6 no longer supports fast mode |
| `CLAUDE_CODE_OTEL_CONTENT_MAX_LENGTH` | Maximum length of content-bearing OpenTelemetry attributes (model responses, tool content, system prompts, raw API bodies), truncation marker included, in UTF-16 code units (default: 61440, i.e. 60 KB). Raise it only if your telemetry backend accepts attribute values larger than 64 KB, or lower it to cut telemetry volume. Requires Claude Code v2.1.214 or later. See [Monitoring](/docs/en/monitoring-usage) |
| `CLAUDE_CODE_OTEL_DIAG_STDERR` | Set to `1` to write OpenTelemetry exporter diagnostic errors, such as a Prometheus port collision, to stderr in a `-p` or Agent SDK session. By default these errors only appear with `--debug`. Requires Claude Code v2.1.179 or later. See [Monitoring](/docs/en/monitoring-usage) |
| `CLAUDE_CODE_OTEL_FLUSH_TIMEOUT_MS` | Timeout in milliseconds for flushing pending OpenTelemetry spans (default: 5000). See [Monitoring](/docs/en/monitoring-usage) |
| `CLAUDE_CODE_OTEL_HEADERS_HELPER_DEBOUNCE_MS` | Interval for refreshing dynamic OpenTelemetry headers in milliseconds (default: 1740000 / 29 minutes). See [Dynamic headers](/docs/en/monitoring-usage#dynamic-headers) |
| `CLAUDE_CODE_OTEL_SHUTDOWN_TIMEOUT_MS` | Timeout in milliseconds for the OpenTelemetry exporter to finish on shutdown (default: 2000). See [Monitoring](/docs/en/monitoring-usage) |
| `CLAUDE_CODE_OVERLOADED_RETRY_BASE_DELAY_MS` | Starting delay in milliseconds of the backoff between retries of a request that the API rejects with a `529` overloaded error (default: 500). Raise it to spread the retries over a longer window when the API is at capacity. Give whole milliseconds from 500 to 32000 in plain digits; Claude Code treats any other value as unset. See [when it has no effect](/docs/en/errors#tune-retry-behavior). Requires Claude Code v2.1.292 or later |
| `CLAUDE_CODE_OVERLOADED_RETRY_MAX_DELAY_MS` | Ceiling in milliseconds on the backoff between retries of a request that the API rejects with a `529` overloaded error (default: 32000). Raise it so that later retries keep spreading apart. Give whole milliseconds from 32000 to 300000 in plain digits; Claude Code treats any other value as unset. Values above 64000 require v2.1.323 or later. See [when it has no effect](/docs/en/errors#tune-retry-behavior). Requires Claude Code v2.1.296 or later |
| `CLAUDE_CODE_PACKAGE_MANAGER_AUTO_UPDATE` | Set to `1` to let Claude Code run your package manager's upgrade command in the background when a new version is available. Applies to Homebrew and WinGet installations. Other package managers continue to show the upgrade command without running it. See [Auto updates](/docs/en/setup#auto-updates) |
| `CLAUDE_CODE_PERFORCE_MODE` | Set to `1` to enable Perforce-aware write protection. When set, Edit, Write, and NotebookEdit fail with a `p4 edit <file>` hint if the target file lacks the owner-write bit, which Perforce clears on synced files until `p4 edit` opens them. This prevents Claude Code from bypassing Perforce change tracking |
| `CLAUDE_CODE_PLUGIN_CACHE_DIR` | Override the plugins root directory. Despite the name, this sets the parent directory, not the cache itself: marketplaces and the plugin cache live in subdirectories under this path. Defaults to `~/.claude/plugins` |
| `CLAUDE_CODE_PLUGIN_DIRS` | Plugin directories to load for the session, each loaded the way a [`--plugin-dir`](/docs/en/plugins/cli-reference#flags-that-load-a-plugin-for-one-session) flag loads it. Separate multiple paths with `:` on Unix or `;` on Windows. Give each path as an absolute path or start it with `~`, because Claude Code skips relative paths. Requires Claude Code v2.1.280 or later. See [Load a plugin for one session](/docs/en/plugins/create#load-a-directory-or-archive-for-one-session) |
| `CLAUDE_CODE_PLUGIN_DIR_WATCH` | Controls whether a [mod](/docs/en/plugins/mods/overview) reloads when its code changes. By default, mods in [skills directories](/docs/en/plugins/org#keep-skills-directory-plugins-loading) reload in sessions that take more than one prompt, [non-interactive](/docs/en/headless) included. Mods in `--plugin-dir` directories reload only in interactive terminal sessions. Set to `1` to reload them as skills-directory mods do, or `0` to turn reloading off everywhere. Requires Claude Code v2.1.287 or later |
| `CLAUDE_CODE_PLUGIN_GIT_TIMEOUT_MS` | Timeout in milliseconds for cloning or refreshing a plugin marketplace (default: 120000). Increase this value for large repositories or slow network connections. See [Git clone timed out](/docs/en/plugins/troubleshooting#git-clone-timed-out-after-120s) |
| `CLAUDE_CODE_PLUGIN_KEEP_MARKETPLACE_ON_FAILURE` | Set to `1` to skip the re-clone attempt and keep using the existing marketplace checkout when a marketplace refresh can't reach or authenticate to the remote. Useful in offline or airgapped environments where re-cloning would fail the same way. See [Marketplace updates fail in offline environments](/docs/en/plugins/troubleshooting#marketplace-updates-keep-failing-offline) |
| `CLAUDE_CODE_PLUGIN_PREFER_HTTPS` | Set to `1` to clone GitHub `owner/repo` shorthand sources over HTTPS instead of SSH. Applies to plugin install and update, and to `/plugin marketplace add` and `update`. Useful in CI runners, containers, or any environment without a configured SSH key for `github.com` |
| `CLAUDE_CODE_PLUGIN_SEED_DIR` | Path to one or more read-only plugin seed directories, separated by `:` on Unix or `;` on Windows. Use this to bundle a pre-populated plugins directory into a container image. Claude Code registers marketplaces from these directories at startup and uses pre-cached plugins without re-cloning. See [Pre-populate plugins for containers](/docs/en/plugins/org#seed-containers-and-ci) |
| `CLAUDE_CODE_POWERSHELL_RESPECT_EXECUTION_POLICY` | Set to `1` to stop Claude Code from passing `-ExecutionPolicy Bypass` when spawning PowerShell for tool calls, hooks, and status line commands, and respect the machine's effective execution policy instead. By default Claude Code bypasses execution policy at process scope so `.ps1` scripts and module imports work on default-Restricted Windows installs. Process-scope bypass never overrides Group Policy `MachinePolicy` or `UserPolicy` regardless of this setting |
| `CLAUDE_CODE_PRINT_BG_WAIT_CEILING_MS` | Ceiling in milliseconds on idle waiting for background work, such as subagents and workflows, after the final turn in [non-interactive mode](/docs/en/headless#background-tasks-at-exit) with the `-p` flag. Idle waiting starts over each time Claude takes a turn to handle a background result. Default: `600000`, or 10 minutes. See [which work outlasts the ceiling or stops early](/docs/en/headless#background-tasks-at-exit). Set to `0` to wait indefinitely. Requires Claude Code v2.1.182 or later |
| `CLAUDE_CODE_PROCESS_WRAPPER` | Launch the processes Claude Code starts from its own binary, such as the background service that hosts [agent view](/docs/en/agent-view) sessions, through a corporate launcher given as an argv prefix like `/opt/corp/launcher`. Set it in the `env` block of user or [managed settings](/docs/en/managed-settings), not as a shell export, so the detached background service inherits it; project and local settings can't set it. Equivalent to the [`processWrapper` setting](/docs/en/settings-reference#processwrapper), which requires Claude Code v2.1.210 or later; this variable takes precedence when both are set. The VS Code extension configures its own launcher separately through its `claudeProcessWrapper` setting. Ignored on Windows. See [Run Claude Code behind a corporate launcher](/docs/en/corporate-launcher) for the value format, what the launcher covers, and the contract the launcher must satisfy. Requires Claude Code v2.1.208 or later |
| `CLAUDE_CODE_PROJECT_DIR_NAME` | Set together with `CLAUDE_CONFIG_DIR` to choose the `projects/` directory name Claude Code stores that session's transcripts and auto memory under, in place of one derived from the working directory path. For example, starting Claude Code with `CLAUDE_CONFIG_DIR=/srv/tenant-a CLAUDE_CODE_PROJECT_DIR_NAME=work claude` stores them under `/srv/tenant-a/projects/work/`. Claude Code ignores this variable when `CLAUDE_CONFIG_DIR` is unset, and reads it only from the environment you start `claude` from, never from a [settings file `env` block](#in-settings-files). See [Name the project directory yourself](/docs/en/sessions#name-the-project-directory-yourself). Requires Claude Code v2.1.234 or later |
| `CLAUDE_CODE_PROMPT_CACHE_TTL` | Set `5m` or `1h`, the only values Claude Code accepts, to choose the [prompt cache TTL](/docs/en/prompt-caching#cache-lifetime) for the main conversation: your interactive, `-p`, and SDK turns, plus the helpers that run inline with them. Takes precedence over the `promptCacheTtl` setting and over `ENABLE_PROMPT_CACHING_1H`, and `FORCE_PROMPT_CACHING_5M` overrides it. The API bills 1-hour cache writes at a higher rate. Requires Claude Code v2.1.242 or later |
| `CLAUDE_CODE_PROPAGATE_TRACEPARENT` | Set to `1` to propagate W3C trace context when `ANTHROPIC_BASE_URL` points at a custom proxy. While tracing is active, Claude Code then adds the `traceparent` header to model requests from your conversation and subagents and to `http` and `sse` MCP requests. Under the same conditions, it sets the `TRACEPARENT` environment variable for some local commands, such as Bash, PowerShell, and hook commands. See [Traces (beta)](/docs/en/monitoring-usage#traces-beta) |
| `CLAUDE_CODE_PROVIDER_MANAGED_BY_HOST` | Set by host platforms that embed Claude Code and manage model provider routing on its behalf. When set, Claude Code ignores provider-selection, endpoint, and authentication variables such as `CLAUDE_CODE_USE_BEDROCK`, `ANTHROPIC_BASE_URL`, and `ANTHROPIC_API_KEY` in settings files, so user settings can't override the host's routing. Claude Code also ignores model-selection keys such as `model`, `fallbackModel`, and `modelOverrides` in [managed settings](/docs/en/managed-settings), whichever managed source delivers them, so the host's model configuration takes precedence over an out-of-date managed model pin. Claude Code also ignores model-selection variables such as `ANTHROPIC_MODEL` and the `ANTHROPIC_DEFAULT_*_MODEL` family in a managed `env` block; an [`availableModels`](/docs/en/model-config#restrict-model-selection) allowlist in managed settings still applies unless the host supplies its own. Claude Code also skips the automatic telemetry opt-out it otherwise applies on third-party providers such as Amazon Bedrock, Claude Platform on AWS, Google Cloud's Agent Platform, and Microsoft Foundry, so telemetry follows the standard `DISABLE_TELEMETRY` opt-out. See [Default behaviors by API provider](/docs/en/data-usage#default-behaviors-by-api-provider) |
| `CLAUDE_CODE_PROXY_RESOLVES_HOSTS` | Set to `1` to allow the proxy to perform DNS resolution instead of the caller. Opt-in for environments where the proxy should handle hostname resolution. When `CLAUDE_CODE_PROVIDER_MANAGED_BY_HOST` is set, set this in the environment of the process that starts Claude Code |
| `CLAUDE_CODE_REMOTE` | Set automatically to `true` when Claude Code is running as a [cloud session](/docs/en/claude-code-on-the-web). Read this from a hook or setup script to detect whether you are in a cloud session |
| `CLAUDE_CODE_REMOTE_SESSION_ID` | Set automatically in [cloud sessions](/docs/en/claude-code-on-the-web) to the current session's ID. Read this to construct a link back to the session transcript. See [Link output back to the session](/docs/en/cloud-environments#link-output-back-to-the-session) |
| `CLAUDE_CODE_RESTORE_CONFIG_FROM_BACKUP` | Set to `1` to have `claude -p` restore a [damaged `~/.claude.json`](/docs/en/errors#configuration-error-in-claude-json) from a backup and keep running. Changes made since that backup are lost. Claude Code ignores this variable in a settings file's `env` block. Requires Claude Code v2.1.348 or later |
| `CLAUDE_CODE_RESTRICTED` | Set to `1` to start the session in restricted mode, the same as passing [`--restricted`](/docs/en/cli-reference#cli-flags). Claude Code ignores this variable in a settings file's `env` block. Requires Claude Code v2.1.248 or later |
| `CLAUDE_CODE_RESUME_HINT_COMMAND` | In a wrapper script that starts Claude Code, set this to the name you type to run the wrapper, such as `mytool`. A local session then prints `mytool --resume <session-id>` at exit in place of `claude --resume <session-id>`. Claude Code ignores a name that doesn't match `^\w[\w-]*$`. It also ignores the variable in a settings file's `env` block. Requires Claude Code v2.1.323 or later |
| `CLAUDE_CODE_RESUME_INTERRUPTED_TURN` | Set to `1` to automatically resume if the previous session ended mid-turn. Used in SDK mode so the model continues without requiring the SDK to re-send the prompt. To turn this off in SDK mode, unset the variable or set it to `0`. For the VS Code chat panel, see [Continue conversations after a reload](/docs/en/vs-code-guide#continue-conversations-after-a-reload) |
| `CLAUDE_CODE_RESUME_INTERRUPTED_TURN_MAX_AGE_MS` | Maximum age in milliseconds of the last transcript message for `CLAUDE_CODE_RESUME_INTERRUPTED_TURN` to continue a turn on resume. Set it when scripts restart long-running agents, so Claude doesn't act on a stale prompt. When unset or `0`, most turns have no age limit, but a turn that ended in an API error has a six-hour limit. A negative or non-numeric value applies a one-hour limit. Requires Claude Code v2.1.211 or later |
| `CLAUDE_CODE_RESUME_PROMPT` | Override the continuation message Claude Code sends to Claude when `CLAUDE_CODE_RESUME_INTERRUPTED_TURN` continues an interrupted turn instead of resending its prompt, or when you resume a [deferred tool call](/docs/en/hooks#defer-a-tool-call-for-later) with `-p`. Defaults to `Continue from where you left off.`. An empty string uses the default |
| `CLAUDE_CODE_RESUME_SHOWS_CUT_OFF_CALLS` | Set to `1` to keep interrupted tool calls, marked as cut off, in a turn that `CLAUDE_CODE_RESUME_INTERRUPTED_TURN` continues. When unset, those calls can be dropped before the turn continues. With `1`, some calls can still be dropped, such as calls to subagents, skills, workflows, and tools that wait on a person. For the VS Code chat panel, see [Continue conversations after a reload](/docs/en/vs-code-guide#continue-conversations-after-a-reload). Requires Claude Code v2.1.309 or later |
| `CLAUDE_CODE_RETRY_WATCHDOG` | Set to `1` for unattended sessions. Keeps retrying `429` and `529` capacity errors past `CLAUDE_CODE_MAX_RETRIES`. Spend limits and exhausted usage credits [can end the retries](/docs/en/errors#when-the-retry-watchdog-stops-retrying). See [retry limits](/docs/en/errors#tune-retry-behavior) and [fast mode](/docs/en/fast-mode#handle-rate-limits). Requires Claude Code v2.1.186 or later |
| `CLAUDE_CODE_RETRY_WATCHDOG_MAX_WAIT_MS` | Maximum time in milliseconds that each API request spends waiting out `429` and `529` capacity errors when `CLAUDE_CODE_RETRY_WATCHDOG` is set. Once that time is spent, the next such error ends the request. Give a positive whole number in plain digits, such as `1800000` for 30 minutes. When unset, the wait has no limit. Requires Claude Code v2.1.295 or later |
| `CLAUDE_CODE_RETRY_WATCHDOG_USAGE_LIMIT_RECHECK_MS` | Minimum interval in milliseconds between checks of whether a [usage limit](/docs/en/errors#youve-hit-your-session-limit) was already lifted, while a request waits for that limit to reset with `CLAUDE_CODE_RETRY_WATCHDOG` set. When a check finds the limit lifted, the request goes out at once. Give a whole number in plain digits from `60000`, one minute, to `10800000`, three hours. Checks are made only for a claude.ai subscription's session or weekly limit while usage credits aren't in use, and not while `CLAUDE_CODE_DISABLE_NONESSENTIAL_TRAFFIC` is set. When this variable is unset or its value is outside that range, no checks are made. Requires Claude Code v2.1.305 or later |
| `CLAUDE_CODE_SAFE_MODE` | Set to `1` to start in safe mode and troubleshoot a broken configuration. With `--bg`, pass [`--safe-mode`](/docs/en/cli-reference#cli-flags) instead. [Some managed configuration stays on](/docs/en/debug-your-config#test-against-a-clean-configuration) |
| `CLAUDE_CODE_SCRIPT_CAPS` | JSON object limiting how many times specific scripts may be invoked per session when `CLAUDE_CODE_SUBPROCESS_ENV_SCRUB` is set. Keys are substrings matched against the command text; values are integer call limits. For example, `{"deploy.sh": 2}` allows `deploy.sh` to be called at most twice. Matching is substring-based so shell-expansion tricks like `./scripts/deploy.sh $(evil)` still count against the cap. Runtime fan-out via `xargs` or `find -exec` is not detected; this is a defense-in-depth control |
| `CLAUDE_CODE_SCROLL_SPEED` | Set the mouse wheel scroll multiplier in [fullscreen rendering](/docs/en/fullscreen#mouse-wheel-scrolling). Accepts any positive value up to 20, including fractional values below 1 such as `0.5` to slow accelerated trackpad and wheel scrolling in terminals that already amplify wheel events. Set to `3` to match `vim` if your terminal sends one wheel event per notch without amplification. Ignored in the JetBrains IDE terminal, where Claude Code uses its own scroll handling |
| `CLAUDE_CODE_SEND_FEEDBACK` | Removed on December 7, 2026, together with the [Claude-drafted feedback](/docs/en/tools-reference#sendfeedback-tool-behavior) it controlled |
| `CLAUDE_CODE_SESSIONEND_HOOKS_TIMEOUT_MS` | Override the time budget in milliseconds for [SessionEnd](/docs/en/hooks#sessionend) hooks. The value is also the timeout for each hook that sets no `timeout` of its own. Applies to session exit, `/clear`, and switching sessions via interactive `/resume`. By default the budget is 1.5 seconds, automatically raised to the highest per-hook `timeout` configured in settings files, up to 60 seconds. Timeouts on plugin-provided hooks do not raise the budget |
| `CLAUDE_CODE_SESSION_ID` | Set automatically to the current session ID in Bash and PowerShell tool subprocesses, [hook command](/docs/en/hooks) subprocesses, and stdio [MCP server](/docs/en/mcp) subprocesses. For Bash, PowerShell, and hooks this matches the `session_id` field in the hook JSON input and is updated on `/clear`. An MCP server subprocess retains the ID it was spawned with. On `--resume <session-id>` it receives the resumed ID, matching hooks and Bash. On `--continue` or `--resume` without an explicit ID it may receive the initial startup ID instead. Use to correlate scripts and external tools with the Claude Code session that launched them |
| `CLAUDE_CODE_SHELL` | Set the shell Claude Code uses to run Bash tool commands. Accepts a path to a `bash` or `zsh` binary, for example `/opt/homebrew/bin/bash`. Other shells such as `fish` are not supported. If the value is not a working `bash` or `zsh` path, Claude Code ignores it and falls back to auto-detection. Auto-detection uses your `$SHELL` when it points to `bash` or `zsh`, otherwise it picks the first working `zsh` then `bash` found on your `PATH` and standard install locations |
| `CLAUDE_CODE_SHELL_PREFIX` | Command prefix that wraps shell commands Claude Code spawns: Bash tool calls, [hook](/docs/en/hooks) commands, [status line](/docs/en/statusline) commands, and stdio [MCP server](/docs/en/mcp) startup commands. PowerShell hooks and exec-form hooks run without the prefix. Useful for logging or auditing. Setting a bare executable path such as `/path/to/logger.sh` runs each command as `/path/to/logger.sh '<command>'`. The wrapper receives the command line as a single shell-quoted argument in `$1`, so the wrapper must re-evaluate `$1` with a shell, for example `exec bash -c "$1"`. Treating `$1` as a bare executable path breaks stdio MCP servers that pass arguments such as `npx -y <package>`. For Bash tool calls, `$1` contains the full shell invocation Claude Code assembles, including environment setup, not only the command Claude ran |
| `CLAUDE_CODE_SHOW_HIDDEN_CHARACTERS` | Set to `1` to show invisible characters in Claude's replies and command output as codes such as `<U+200B>`, or `0` to leave them invisible. Requires Claude Code v2.1.326 or later |
| `CLAUDE_CODE_SIMPLE` | Set to `1` to run with a minimal system prompt and the Bash, file read, and file edit tools. MCP tools from `--mcp-config` are still available. For the Anthropic API, set `ANTHROPIC_API_KEY` in the environment or supply an `apiKeyHelper` in `--settings`. Equivalent to passing [`--bare`](/docs/en/headless#start-faster-with-bare-mode) |
| `CLAUDE_CODE_SIMPLE_SYSTEM_PROMPT` | Choose between Claude Code's full system prompt and a shorter one with abbreviated tool descriptions. When unset, Haiku 4.5, Sonnet 5, Opus 4.7, and earlier models in those families use the full prompt by default, and newer models use the shorter one. Set to `1` to use the shorter prompt on any model. Set to `0`, `false`, `no`, or `off` to use the full prompt on any model, even where an experiment or server configuration would otherwise select the shorter one. Either prompt keeps the full tool set, hooks, MCP servers, and CLAUDE.md discovery |
| `CLAUDE_CODE_SKIP_ANTHROPIC_AWS_AUTH` | Skip client-side authentication for [Claude Platform on AWS](/docs/en/claude-platform-on-aws), for gateways that sign requests themselves |
| `CLAUDE_CODE_SKIP_ANTHROPIC_GOOGLE_CLOUD_AUTH` | Skip Google Cloud authentication for [Claude Models on Google Cloud (Anthropic managed)](/docs/en/claude-models-on-google-cloud-anthropic-managed), for gateways that attach the credentials themselves |
| `CLAUDE_CODE_SKIP_AWS_CRED_CACHE` | Set to `1` to turn off the in-process cache of credentials resolved from the AWS default credential provider chain, so Claude Code resolves the chain on every API request. With the cache off, an SSO-backed profile requests credentials from IAM Identity Center on every request. See [credential caching and resolution timeout](/docs/en/amazon-bedrock#credential-caching-and-resolution-timeout) |
| `CLAUDE_CODE_SKIP_BEDROCK_AUTH` | Skip AWS authentication for Amazon Bedrock (for example, when using an LLM gateway) |
| `CLAUDE_CODE_SKIP_FAST_MODE_NETWORK_ERRORS` | Set to `1` to treat a failed [fast mode](/docs/en/fast-mode#use-fast-mode-behind-proxies-and-llm-gateways) availability check as available, for networks that block the check's direct request to `api.anthropic.com`. Claude Code still honors a "disabled by your organization" response |
| `CLAUDE_CODE_SKIP_FAST_MODE_ORG_CHECK` | Set to `1` to skip the client-side [fast mode](/docs/en/fast-mode#use-fast-mode-behind-proxies-and-llm-gateways) availability check, for proxies that intercept the check's request rather than refuse it |
| `CLAUDE_CODE_SKIP_FOUNDRY_AUTH` | Skip Azure authentication for Microsoft Foundry, for a proxy or gateway that injects its own `Authorization` header. Claude Code sends requests without an Azure credential and preserves the `Authorization` header you supply, for example through `ANTHROPIC_CUSTOM_HEADERS`. Ignored when `ANTHROPIC_FOUNDRY_API_KEY` or `ANTHROPIC_FOUNDRY_AUTH_TOKEN` is set |
| `CLAUDE_CODE_SKIP_MANTLE_AUTH` | Skip AWS authentication for Amazon Bedrock Mantle (for example, when using an LLM gateway) |
| `CLAUDE_CODE_SKIP_MODEL_ACCESS_MEMORY` | The [startup model checks](/docs/en/amazon-bedrock#startup-model-checks) on [Amazon Bedrock](/docs/en/amazon-bedrock) and [Google Cloud's Agent Platform](/docs/en/google-vertex-ai) remember on this machine which models they found your account can't invoke, for up to a day. Set to `1` to turn that memory off. Requires Claude Code v2.1.285 or later |
| `CLAUDE_CODE_SKIP_PROMPT_HISTORY` | Set to `1` to skip writing prompt history and session transcripts to disk in an interactive, `-p`, or Agent SDK session. Useful for ephemeral scripted sessions |
| `CLAUDE_CODE_SKIP_VERTEX_AUTH` | Skip Google authentication for Google Cloud's Agent Platform (for example, when using an LLM gateway) |
| `CLAUDE_CODE_STARTUP_FAILURE_RESULTS` | Set to `1` to have a session started with `--output-format stream-json` write a [result message naming why Claude Code refused to start](/docs/en/agent-sdk/typescript#startup_failure_reason) for startup failures that otherwise end with stderr alone. Requires Claude Code v2.1.274 or later |
| `CLAUDE_CODE_STOP_HOOK_BLOCK_CAP` | Maximum number of consecutive times a [Stop](/docs/en/hooks#stop) or [SubagentStop](/docs/en/hooks#subagentstop) hook may block the turn from ending before Claude Code overrides it and ends the turn anyway (default: 8). Set to `0` to disable the cap. Raise this if your hook legitimately needs more iterations to resolve |
| `CLAUDE_CODE_STRICT_INLINE_SHELL_RM_PROMPT` | Set to `1` to flag more of the [`-c` scripts](/docs/en/permission-modes#removals-inside-nested-commands-and-inline-scripts) that Claude Code can't check, including ones that name neither `rm` nor `rmdir`. Set it in the environment that launches Claude Code, not a settings `env` block. Has no effect when `CLAUDE_CODE_DISABLE_INLINE_SHELL_RM_PROMPT` is `1`. Requires Claude Code v2.1.299 or later |
| `CLAUDE_CODE_SUBAGENT_EFFORT` | The default [effort level](/docs/en/model-config#adjust-effort-level) for [subagents](/docs/en/sub-agents#choose-an-effort-level) and [workflow](/docs/en/workflows) agents: `low`, `medium`, `high`, `xhigh`, or `max`. It doesn't apply to forks, forked skills, or teammates. Requires Claude Code v2.1.315 or later |
| `CLAUDE_CODE_SUBAGENT_HISTORY` | Set to `0` to hide the **Earlier in this session** row in `/tasks`. That row lists [subagents that have ended](/docs/en/sub-agents#finished-subagents-in-the-panel-and-task-list) |
| `CLAUDE_CODE_SUBAGENT_MODEL` | The default model for [subagents](/docs/en/sub-agents#choose-a-model), [agent team](/docs/en/agent-teams#specify-teammates-and-models) teammates, and [workflow](/docs/en/workflows) agents that aren't assigned a model another way. Accepts an alias such as `haiku` or a full model name. Two sources take precedence over it: a model Claude passes when it spawns the agent, and a `model` field in the agent's definition, including `inherit`. To change that, set [`CLAUDE_CODE_SUBAGENT_MODEL_FORCE`](/docs/en/sub-agents#run-every-subagent-on-one-model). See [Choose a model](/docs/en/sub-agents#choose-a-model) for the full order. Setting it to `inherit` is the same as leaving it unset. Before v2.1.251, this variable overrode both the per-invocation model and the definition's `model` field |
| `CLAUDE_CODE_SUBAGENT_MODEL_FORCE` | Set to `1` to force one model onto subagents, teammates, and workflow agents. [Run every subagent on one model](/docs/en/sub-agents#run-every-subagent-on-one-model) says which model that is. Requires Claude Code v2.1.257 or later |
| `CLAUDE_CODE_SUBAGENT_PROMPT_CACHE_TTL` | Set `5m` or `1h`, the only values Claude Code accepts, to choose the [prompt cache TTL](/docs/en/prompt-caching#cache-lifetime) for requests outside the main conversation, such as [subagents](/docs/en/sub-agents), workflows, and background work. Takes precedence over the `subagentPromptCacheTtl` setting and over `ENABLE_PROMPT_CACHING_1H`, and `FORCE_PROMPT_CACHING_5M` overrides it. The API bills 1-hour cache writes at a higher rate. Requires Claude Code v2.1.242 or later |
| `CLAUDE_CODE_SUBPROCESS_ENV_SCRUB` | Set to `1` to strip credentials from the environments of the subprocesses Claude Code starts, such as Bash commands, hooks, and stdio MCP servers. The scrub recognizes a credential by its variable name or its value, and it leaves GitHub tokens and proxy settings in place. See [What the subprocess environment scrub removes](#what-the-subprocess-environment-scrub-removes). `claude-code-action` sets this automatically when `allowed_non_write_users` is configured |
| `CLAUDE_CODE_SYNC_PLUGIN_INSTALL` | Set to `1` in non-interactive mode with the `-p` flag to wait for plugin installation to complete before the first query. Without this, plugins install in the background and may not be available on the first turn |
| `CLAUDE_CODE_SYNC_PLUGIN_INSTALL_TIMEOUT_MS` | Timeout in milliseconds for the stage of synchronous plugin installation that includes adding marketplaces. When exceeded, Claude Code moves on to loading plugins from the marketplaces added so far. When unset, Claude Code waits until that stage completes |
| `CLAUDE_CODE_SYNC_SKILLS` | Set to `1` to make Claude Code download the skills enabled for your claude.ai account. A `-p` run on a machine that hasn't synced skills before also waits up to `CLAUDE_CODE_SYNC_SKILLS_WAIT_TIMEOUT_MS` for the skill list. Requires claude.ai authentication. Terminal sessions where you sign in with your claude.ai account [sync these skills](/docs/en/skills#where-synced-skills-load) without this variable. In an interactive session, the variable requires v2.1.323 or later |
| `CLAUDE_CODE_SYNC_SKILLS_INSTALL_TIMEOUT_MS` | Timeout in milliseconds for the skills resync that runs mid-session when an app built on the [Agent SDK](/docs/en/agent-sdk/typescript#query-object) reloads skills (default: 30000). When exceeded, the reload continues with whichever skills have arrived, and the remaining downloads finish in the background |
| `CLAUDE_CODE_SYNC_SKILLS_WAIT_TIMEOUT_MS` | Timeout in milliseconds for the skill list wait that `CLAUDE_CODE_SYNC_SKILLS` describes (default: 5000). When exceeded, the first query runs with whichever skills have arrived |
| `CLAUDE_CODE_SYNTAX_HIGHLIGHT` | Set to `false` to disable syntax highlighting in diffs, code blocks, and file previews. Before v2.1.339, the variable covers diffs only |
| `CLAUDE_CODE_TASK_LIST_ID` | Share a task list across sessions. Set the same ID in multiple Claude Code instances to coordinate on a shared task list, in [sessions that have the Task tools](/docs/en/tools-reference#task-tool-availability). See [Task list](/docs/en/interactive-mode#task-list) |
| `CLAUDE_CODE_TMPDIR` | Override the temp directory used for internal temp files. Claude Code appends `/claude-{uid}/` to this path on Unix, or `/claude/` on Windows. Default: `/tmp` on macOS, `os.tmpdir()` on Linux and Windows. On macOS and Linux, [sandboxed](/docs/en/sandboxing) Bash subprocesses receive a short fallback `$TMPDIR` under the system default when your override is a long path, since some tools fail when temp paths get too long. Unsandboxed Bash commands inherit your shell's `$TMPDIR` when it is set. On native Windows, when your shell doesn't set `$TMPDIR`, a Bash command that references `$TMPDIR` receives your override, or `%TEMP%` when you haven't set one. Claude Code's own temp files always use your override. Set it in your shell, user settings, or managed settings. Ignored in [project and local settings](/docs/en/settings-reference#variables-claude-code-ignores-in-env) |
| `CLAUDE_CODE_TMUX_TRUECOLOR` | Set to any non-empty value, such as `1`, to allow 24-bit truecolor output inside tmux. **Setting it to `0` or `false` still allows truecolor**, unlike most on/off variables; unset the variable to restore the 256-color clamp. By default, Claude Code clamps to 256 colors when `$TMUX` is set because tmux does not pass through truecolor escape sequences unless configured to. Set this after adding `set -ga terminal-overrides ',*:Tc'` to your `~/.tmux.conf`. See [Terminal configuration](/docs/en/terminal-config) for other tmux settings |
| `CLAUDE_CODE_TOOL_MEMORY_CGROUP_EXCLUDE` | On Linux and WSL, set to a comma-separated list of the kinds of processes Claude Code [excludes from the tool memory cap](/docs/en/tools-reference#memory-limit-on-linux-and-wsl), such as `mcp` or `lsp`. Set `none` to cap every kind, or `all-new` to cap only Bash, PowerShell, and Monitor tool commands. Claude Code keeps Bash, PowerShell, and Monitor tool commands under the cap whatever you list. Requires Claude Code v2.1.246 or later |
| `CLAUDE_CODE_TOOL_MEMORY_LIMIT` | On Linux and WSL, set to a size such as `4G` to [cap the memory that Bash and PowerShell tool commands can use](/docs/en/tools-reference#memory-limit-on-linux-and-wsl), and Monitor tool commands on v2.1.246 or later. Write the size in plain digits, alone for a number of bytes or with a `K`, `M`, `G`, or `T` suffix. Set `0` or `off` to turn the cap off. Once the first process Claude Code starts has turned the cap on or off, a changed value takes effect the next time you launch `claude`. Requires Claude Code v2.1.233 or later |
| `CLAUDE_CODE_TRANSCRIPT_LOCAL_GC` | Set to `1` to limit how large the [transcript file](/docs/en/sessions#where-transcripts-are-stored) of a long `-p` or Agent SDK session grows. After each compaction, once the file is larger than 5 MB, Claude Code removes the history from before that compaction. On v2.1.296 or later, the file stays as it is when removing that history would shrink it by less than 10%. Resuming the session restores the same conversation whether or not the file was trimmed. Set it in the environment you start Claude Code from, since a settings `env` block can't turn it on. Requires Claude Code v2.1.287 or later |
| `CLAUDE_CODE_USER_DIALOG_TIMEOUT_MS` | Deadline in milliseconds for the dialogs that [`dialogExpiry`](/docs/en/settings-reference#dialogexpiry) covers. Overrides that setting. `0` or a negative value disables the deadline. Ignored in [project and local settings](/docs/en/settings-reference#variables-claude-code-ignores-in-env) |
| `CLAUDE_CODE_USE_ANTHROPIC_AWS` | Use [Claude Platform on AWS](/docs/en/claude-platform-on-aws) |
| `CLAUDE_CODE_USE_ANTHROPIC_GOOGLE_CLOUD` | Use [Claude Models on Google Cloud (Anthropic managed)](/docs/en/claude-models-on-google-cloud-anthropic-managed) |
| `CLAUDE_CODE_USE_BEDROCK` | Use [Amazon Bedrock](/docs/en/amazon-bedrock) |
| `CLAUDE_CODE_USE_FOUNDRY` | Use [Microsoft Foundry](/docs/en/microsoft-foundry) |
| `CLAUDE_CODE_USE_MANTLE` | Use the Amazon Bedrock [Mantle endpoint](/docs/en/amazon-bedrock#use-the-mantle-endpoint) |
| `CLAUDE_CODE_USE_POWERSHELL_TOOL` | On Linux, macOS, and WSL, set to `1` to enable the [PowerShell tool](/docs/en/tools-reference#powershell-tool), which requires `pwsh` on your `PATH`. On Windows without Git Bash, the tool is enabled automatically. On Windows with Git Bash, it's on by default for claude.ai and Console accounts; set to `0` to turn it off. With Git Bash, set to `1` to enable it in Amazon Bedrock, Google Cloud's Agent Platform, and Microsoft Foundry sessions |
| `CLAUDE_CODE_USE_VERTEX` | Use [Google Cloud's Agent Platform](/docs/en/google-vertex-ai) |
| `CLAUDE_CODE_WARN_DISK_FREE_GIB` | Set to a whole number of GiB, such as `10`, to have Claude Code warn Claude when free space on the working directory's filesystem falls below that amount. The warning is a system reminder saying how much is free. The reminder is off when the variable is unset, `0`, or not plain digits. Set it in the environment that launches Claude Code, since Claude Code ignores a copy delivered through a settings `env` block. Requires Claude Code v2.1.304 or later |
| `CLAUDE_CODE_WARN_MEMORY_FREE_GIB` | On Linux and WSL, set to a whole number of GiB such as `4` to have Claude Code warn Claude when available memory falls below that amount. The warning is a system reminder saying how much is available. The reminder is off when the variable is unset, `0`, or not plain digits. Set it in the environment that launches Claude Code, since Claude Code ignores a copy delivered through a settings `env` block. Requires Claude Code v2.1.304 or later |
| `CLAUDE_CODE_WEBFETCH_CACHE_TTL_MS` | Set to the number of milliseconds [WebFetch](/docs/en/tools-reference#webfetch-tool-behavior) keeps each fetched page cached. The default is `900000`, which is 15 minutes. Takes plain digits only; `0`, a decimal, or any other spelling keeps the default. Claude Code reads the value once per launch, so a change in a settings `env` block applies when you next launch `claude` |
| `CLAUDE_CODE_WEBFETCH_DEADLINE_MS` | Upper bound in milliseconds on how long [WebFetch](/docs/en/tools-reference#webfetch-tool-behavior) waits for a page to download, including any redirects it follows. A download that hasn't completed by then fails with a deadline error. The default is `300000`, which is five minutes. Set to `0` to remove the limit. Takes plain digits only; a decimal or any other spelling keeps the default. Requires Claude Code v2.1.268 or later |
| `CLAUDE_CODE_WEBFETCH_SILENCE_MS` | Maximum milliseconds that [WebFetch](/docs/en/tools-reference#webfetch-tool-behavior) waits with no data before failing with a message such as `No data for 30s`. Default `30000` on v2.1.336 or later. Set to `0` to turn this limit off. With `0` or a value above `60000`, a fetch can still time out after 60 seconds with no data. Setting a value removes a 10-second connection limit on v2.1.359 or later. Requires Claude Code v2.1.333 or later |
| `CLAUDE_CODE_WEB_SEARCH_MODEL` | Model that runs [WebSearch](/docs/en/tools-reference#websearch-tool-behavior) searches and summarizes the results in local sessions: an alias such as `sonnet`, a full model ID, or `inherit` for the model that requested the search. Claude Code ignores a model that [`availableModels`](/docs/en/model-config#restrict-model-selection) blocks. Requires Claude Code v2.1.349 or later |
| `CLAUDE_CODE_WEB_SEARCH_REFILLS_PER_HOUR` | Rate at which a session's [WebSearch limit](/docs/en/tools-reference#session-search-limit) refills, in calls per hour. The default is `100` in an interactive terminal session. In a [non-interactive](/docs/en/headless) session the default is `0`, which turns refill off. Takes plain digits only; any other spelling reads as unset. Requires Claude Code v2.1.290 or later |
| `CLAUDE_CODE_WORKER_CHECKIN_SCHEDULE` | When `CLAUDE_AUTO_BACKGROUND_TASKS` is set to `1`, how long Claude Code waits before each reminder to Claude to check on [background subagents](/docs/en/sub-agents#run-subagents-in-foreground-or-background) that are still running. Takes one or more comma-separated waits in whole seconds from `1` to `86400`, such as `600` or `600,1800,3600`. Each value is the wait before the next reminder, and the last value repeats. Takes plain digits only; any other value or spelling reads as unset. When unset, there are no reminders. Requires Claude Code v2.1.283 or later |
| `CLAUDE_CODE_WORKFLOW_MAX_CONCURRENT_AGENTS` | How many agents a single [workflow](/docs/en/workflows) run executes at once, from `1` to `256`. By default, a run executes up to 16 agents at once, fewer when Claude Code has fewer CPUs available; queued `agent()` calls wait for a free slot. Each running agent's transcript stays in Claude Code's memory, so higher values raise memory use. Takes plain digits only; out-of-range values and other spellings keep the default. Requires Claude Code v2.1.269 or later |
| `CLAUDE_CODE_WORKFLOW_PREFIX_STAGGER_MS` | Upper bound in milliseconds on how long a [workflow](/docs/en/workflows) agent waits for a same-prefix sibling's first response to begin before sending its own first request. When a fan-out starts several agents that share a [prompt-cache prefix](/docs/en/workflows#prompt-caching-in-a-fan-out), Claude Code holds all but the first agent for up to this long so the rest read the cached prefix instead of each processing it uncached. Default `5000`. Set to `0` to disable the wait. When `DISABLE_PROMPT_CACHING` is set, agents never wait. Requires Claude Code v2.1.229 or later |
| `CLAUDE_CODE_YOU_SHOULD_KNOW_DEBUG` | Set to `1` to show, above the prompt, a line for each of the last three checks the [You should know mod](/docs/en/interactive-mode#you-should-know-suggestions) made in this session. Use it to confirm the mod is checking when no notes appear. Requires Claude Code v2.1.287 or later |
| `CLAUDE_CONFIG_DIR` | Override the configuration directory (default: `~/.claude`). All settings, session history, and plugins are stored under this path. For credentials, see [where Claude Code stores credentials](/docs/en/authentication#credential-management). Useful for running multiple accounts side by side: for example, `alias claude-work='CLAUDE_CONFIG_DIR=~/.claude-work claude'`. Set it in your shell, user settings, or managed settings. In a settings file, write the [absolute path](#in-settings-files). Ignored in [project and local settings](/docs/en/settings-reference#variables-claude-code-ignores-in-env) |
| `CLAUDE_EFFORT` | Set automatically in Bash tool subprocesses and hook commands to the [effort level](/docs/en/model-config#adjust-effort-level) setting when the subprocess starts: `low`, `medium`, `high`, `xhigh`, or `max`. Matches the `effort.level` field passed to [hooks](/docs/en/hooks). Only set when the current model supports the effort parameter |
| `CLAUDE_ENABLE_BYTE_WATCHDOG` | Set to `1` to force-enable the byte-level streaming idle watchdog, or set to `0` to force-disable it. `0` also turns off the [first-byte deadline](/docs/en/network-config#streaming-idle-watchdogs) on the connections where that deadline runs. When unset, the watchdog is enabled by default for direct Anthropic API and [Claude Platform on AWS](/docs/en/claude-platform-on-aws) connections, and for streaming responses on [gateway](/docs/en/gateways) connections reached through `ANTHROPIC_BASE_URL` or `ANTHROPIC_AWS_BASE_URL` |
| `CLAUDE_ENABLE_BYTE_WATCHDOG_BEDROCK` | Set to `1` to enable the byte-level streaming idle watchdog on Amazon Bedrock `vnd.amazon.eventstream` responses, which also enables the [first-byte deadline](/docs/en/network-config#streaming-idle-watchdogs) on Bedrock streaming requests. Off by default. Configure the timeout with `CLAUDE_STREAM_IDLE_TIMEOUT_MS` |
| `CLAUDE_ENABLE_STREAM_WATCHDOG` | Set to `0` to force-disable the event-level streaming idle watchdog, or set to `1` to force-enable it. When unset, the watchdog is on by default for all providers. Configure the timeout with `CLAUDE_STREAM_IDLE_TIMEOUT_MS`; for the other stall timers that run alongside this one, see [Streaming idle watchdogs](/docs/en/network-config#streaming-idle-watchdogs) |
| `CLAUDE_ENV_FILE` | Path to a shell script whose contents Claude Code runs before each Bash command in the same shell process, so exports in the file are visible to the command. Use to persist virtualenv or conda activation across commands. PowerShell commands receive its variables too, in v2.1.296 or later, under the conditions in [Persisted variables in PowerShell commands](/docs/en/hooks#persisted-variables-in-powershell-commands). Also populated dynamically by [SessionStart](/docs/en/hooks#persist-environment-variables), [Setup](/docs/en/hooks#setup), [CwdChanged](/docs/en/hooks#cwdchanged), and [FileChanged](/docs/en/hooks#filechanged) hooks |
| `CLAUDE_GATEWAY_KEY_EXCHANGES` | On a [Claude apps gateway](/docs/en/claude-apps-gateway) host, a colon-separated list of TLS key exchanges the gateway offers when it connects out, preferred first, such as `X25519MLKEM768:P-384:P-256:X25519`. A server that accepts none of them refuses the connection, and an unknown name stops the gateway from starting. Postgres connections use the list only with `sslmode=verify-ca` or `sslmode=verify-full`. Requires Claude Code v2.1.348 or later |
| `CLAUDE_JOB_DIR` | Set by Claude Code in each [background session](/docs/en/agent-view) to that session's `~/.claude/jobs/<id>` directory. Shell commands that the session runs inherit it. Write scratch files to [`$CLAUDE_JOB_DIR/tmp`](/docs/en/agent-view#where-state-is-stored). Claude's `Write` and `Edit` calls there don't prompt for permission, and the directory is removed when the session is deleted |
| `CLAUDE_PID` | Claude Code sets this to its own process ID in the subprocesses it spawns: Bash and PowerShell tool commands and hook commands. On Linux, the Bash tool's shell integration uses it to refuse a `pkill` pattern that would match the Claude Code process itself; see [the error reference](/docs/en/errors#pkill-pattern-matches-the-claude-code-process). Read it from your own scripts to identify or signal the parent Claude Code process deliberately. Requires Claude Code v2.1.214 or later |
| `CLAUDE_REMOTE_CONTROL_SESSION_NAME_PREFIX` | Prefix for auto-generated [Remote Control](/docs/en/remote-control) session names when no explicit name is provided. Defaults to your machine's hostname, producing names like `myhost-graceful-unicorn`. The `--remote-control-session-name-prefix` CLI flag sets the same value for a single invocation |
| `CLAUDE_STREAM_FIRST_BYTE_TIMEOUT_MS` | Deadline in milliseconds for the first response byte of a streaming request, on the connections where the [first-byte deadline](/docs/en/network-config#streaming-idle-watchdogs) runs. For how Claude Code clamps and extends your value, see [No response from API](/docs/en/errors#no-response-from-api) |
| `CLAUDE_STREAM_IDLE_TIMEOUT_MS` | Timeout in milliseconds before the event- and byte-level streaming idle watchdogs close a stalled connection. When you set this variable explicitly, the minimum is `300000` (5 minutes); lower values are silently clamped to absorb extended thinking pauses and proxy buffering, and the byte-level watchdog caps the value at 30 minutes. `CLAUDE_BYTE_STREAM_IDLE_TIMEOUT_MS` takes precedence over this variable for the byte-level watchdog. For the per-watchdog unset defaults, see [Streaming idle watchdogs](/docs/en/network-config#streaming-idle-watchdogs) |
| `CLAUDE_SUBAGENT_BG_SHELL_MAX_MS` | Removed in v2.1.260 and now a no-op. Previously capped how long a [background shell command](/docs/en/interactive-mode#background-bash-commands) that a [subagent](/docs/en/sub-agents) started could run, in milliseconds, with a 60-minute default. See [the background command lifetime rules](/docs/en/tools-reference#background-commands) |
| `DEBUG` | Set to `1` to enable debug mode, equivalent to launching with [`--debug`](/docs/en/cli-reference#cli-flags). Debug logs are written to `~/.claude/debug/<session-id>.txt`, or to the path set by `CLAUDE_CODE_DEBUG_LOGS_DIR`. Only the truthy values `1`, `true`, `yes`, and `on` enable debug mode, so namespace patterns like `DEBUG=express:*` set for other tools do not trigger it |
| `DISABLE_AUTOUPDATER` | Set to `1` to disable automatic background updates. Manual `claude update` still works. Use `DISABLE_UPDATES` to block both |
| `DISABLE_AUTO_COMPACT` | Set to `1` to disable automatic compaction, along with [idle compaction](/docs/en/settings-reference#idlecompaction). The manual `/compact` command remains available. Use when you want explicit control over when compaction occurs. Overrides the [`autoCompactEnabled`](/docs/en/settings-reference#autocompactenabled) setting |
| `DISABLE_COMPACT` | Set to `1` to disable all compaction, including `/compact` and the [rewind menu's summarize options](/docs/en/checkpointing#rewind-and-summarize) |
| `DISABLE_COST_WARNINGS` | Set to `1` to disable cost warning messages |
| `DISABLE_DOCTOR_COMMAND` | Set to `1` to hide the [`/doctor`](/docs/en/commands#all-commands) setup checkup skill and its `/checkup` alias. Useful for managed deployments where users shouldn't run setup diagnostics from a session. The `claude doctor` terminal command still runs |
| `DISABLE_ERROR_REPORTING` | Set to any non-empty value, such as `1`, to opt out of error reporting. **Setting it to `0` or `false` still opts out**, unlike most on/off variables; unset the variable to turn error reporting back on |
| `DISABLE_EXTRA_USAGE_COMMAND` | Set to `1` to hide the `/usage-credits` command that lets users purchase additional usage beyond rate limits |
| `DISABLE_FEEDBACK_COMMAND` | Set to `1` to disable the `/feedback` command and [Claude-drafted feedback](/docs/en/tools-reference#sendfeedback-tool-behavior). Also disables `/bug` and `/share`, which report through the same path; before v2.1.212 they were aliases of `/feedback`, so the command was disabled under every name. The older name `DISABLE_BUG_COMMAND` is also accepted |
| `DISABLE_GROWTHBOOK` | Set to `1` to turn off [feature-flag fetching](#features-that-need-feature-flag-fetching). Requires Claude Code v2.1.124 or later. Superseded by `CLAUDE_CODE_DISABLE_FEATURE_FLAGS`, which requires v2.1.319 or later: use that name unless a machine on v2.1.318 or earlier reads the configuration. This name still works |
| `DISABLE_INSTALLATION_CHECKS` | Set to `1` to disable installation warnings. Use only when manually managing the installation location, as this can mask issues with standard installations |
| `DISABLE_INSTALL_GITHUB_APP_COMMAND` | Set to `1` to hide the `/install-github-app` command. Already hidden when using third-party providers (Amazon Bedrock, Google Cloud's Agent Platform, or Microsoft Foundry) |
| `DISABLE_INTERLEAVED_THINKING` | Set to `1` to prevent sending the interleaved-thinking beta header. Useful when your LLM gateway or provider does not support [interleaved thinking](https://platform.claude.com/docs/en/build-with-claude/thinking/interleaved) |
| `DISABLE_LOGIN_COMMAND` | Set to `1` to hide the `/login` command. Useful when authentication is handled externally via API keys or `apiKeyHelper` |
| `DISABLE_LOGOUT_COMMAND` | Set to `1` to hide the `/logout` command |
| `DISABLE_PROMPT_CACHING` | Set to `1` to disable [prompt caching](/docs/en/prompt-caching#disable-prompt-caching) for all models (takes precedence over per-model settings) |
| `DISABLE_PROMPT_CACHING_FABLE` | Set to `1` to disable prompt caching for Fable models |
| `DISABLE_PROMPT_CACHING_HAIKU` | Set to `1` to disable prompt caching for the [default Haiku model](/docs/en/prompt-caching#disable-prompt-caching), wherever it runs |
| `DISABLE_PROMPT_CACHING_OPUS` | Set to `1` to disable prompt caching for the [default Opus model](/docs/en/prompt-caching#disable-prompt-caching) |
| `DISABLE_PROMPT_CACHING_SONNET` | Set to `1` to disable prompt caching for the [default Sonnet model](/docs/en/prompt-caching#disable-prompt-caching) |
| `DISABLE_TELEMETRY` | Set to any non-empty value, such as `1`, to opt out of telemetry. **Setting it to `0` or `false` still opts out**, unlike most on/off variables; unset the variable to turn telemetry back on. Telemetry events don't include user data like code, file paths, or Bash commands. Also disables [feature-flag fetching](#features-that-need-feature-flag-fetching). See [Turn telemetry off for your organization](/docs/en/managed-settings#turn-telemetry-off-for-your-organization) |
| `DISABLE_UPDATES` | Set to `1` to block all updates including manual `claude update` and `claude install`. Stricter than `DISABLE_AUTOUPDATER`. Use when distributing Claude Code through your own channels and users should not self-update |
| `DISABLE_UPGRADE_COMMAND` | Set to `1` to hide the `/upgrade` command |
| `DO_NOT_TRACK` | Set to `1` to opt out of telemetry, with the same effect as `DISABLE_TELEMETRY`, including on [feature-flag fetching](#features-that-need-feature-flag-fetching). Claude Code reads this variable as a standard boolean, so `0` leaves telemetry on, and honors it as the cross-tool convention recognized by many developer CLIs |
| `ENABLE_BETA_TRACING_DETAILED` | Set to `1`, and set `BETA_TRACING_ENDPOINT` to your OTLP/HTTP collector endpoint, to turn on [detailed beta tracing](/docs/en/monitoring-usage#traces-beta), which adds content-bearing span attributes and the `claude_code.hook` span. Interactive CLI sessions also require your organization to be allowlisted for the beta. Both variables are ignored in [project and local settings](/docs/en/settings-reference#variables-claude-code-ignores-in-env) |
| `ENABLE_CLAUDEAI_MCP_SERVERS` | Set to `false` to stop Claude Code from fetching [claude.ai MCP servers](/docs/en/mcp#use-mcp-servers-from-claude-ai). Enabled by default for logged-in users. To turn them off from a settings file, use the [`disableClaudeAiConnectors`](/docs/en/settings-reference#disableclaudeaiconnectors) setting instead |
| `ENABLE_PROMPT_CACHING_1H` | Set to `1` to request a 1-hour [prompt cache TTL](/docs/en/prompt-caching#cache-lifetime) instead of the default 5 minutes. Intended for API key, [Amazon Bedrock](/docs/en/amazon-bedrock), [Google Cloud's Agent Platform](/docs/en/google-vertex-ai), [Microsoft Foundry](/docs/en/microsoft-foundry), and [Claude Platform on AWS](/docs/en/claude-platform-on-aws) users. For subscription users within included usage, Claude Code requests the 1-hour TTL automatically on the [main conversation](/docs/en/prompt-caching#which-ttl-each-request-gets). Subscription users drawing on [usage credits](https://support.claude.com/en/articles/12429409-extra-usage-for-paid-claude-plans) can set it to keep the 1-hour TTL. 1-hour cache writes are billed at a higher rate. To choose the TTL separately for the main conversation and for requests outside it, use `CLAUDE_CODE_PROMPT_CACHE_TTL` and `CLAUDE_CODE_SUBAGENT_PROMPT_CACHE_TTL`, which take precedence over this variable |
| `ENABLE_PROMPT_CACHING_1H_BEDROCK` | Deprecated. Use `ENABLE_PROMPT_CACHING_1H` instead. Has no effect on [Claude apps gateway](/docs/en/claude-apps-gateway) sessions, even when the gateway routes to Amazon Bedrock |
| `ENABLE_TOOL_SEARCH` | Controls [MCP tool search](/docs/en/mcp#scale-with-mcp-tool-search). Unset or `true` defers MCP tools, except in the [cases that keep tool search off](/docs/en/mcp#configure-tool-search). `auto` turns tool search on once definitions reach 10% of the context window. `auto:N` sets a custom threshold, such as `auto:5` for 5%. `false` loads all tools upfront. If a gateway rejects tool search, see [Tool search through an LLM gateway](/docs/en/mcp#tool-search-through-a-gateway) |
| `FORCE_AUTOUPDATE_PLUGINS` | Set to `1` to force plugin auto-updates even when the main auto-updater is disabled via `DISABLE_AUTOUPDATER` |
| `FORCE_HYPERLINK` | Set to `1` to enable clickable OSC 8 hyperlinks when your terminal supports them but isn't auto-detected. When unset, Claude Code enables most hyperlinks only when it detects terminal support. The footer [PR or merge request badge](/docs/en/interactive-mode#pr-review-status) and long sign-in URLs are links either way. Set `0`, `false`, `no`, or `off` to render all of them as plain text. Before v2.1.314, `false`, `no`, and `off` enabled hyperlinks instead |
| `FORCE_PROMPT_CACHING_5M` | Set to `1` to force the 5-minute prompt cache TTL even when 1-hour TTL would otherwise apply. Overrides `CLAUDE_CODE_PROMPT_CACHE_TTL`, `CLAUDE_CODE_SUBAGENT_PROMPT_CACHE_TTL`, `ENABLE_PROMPT_CACHING_1H`, and the `promptCacheTtl` and `subagentPromptCacheTtl` settings |
| `HTTP_PROXY` | Specify HTTP proxy server for network connections |
| `HTTPS_PROXY` | Specify HTTPS proxy server for network connections |
| `IS_DEMO` | Set to `1` to enable demo mode: hides your email and organization name from the header and `/status` output, and skips onboarding. Useful when streaming or recording a session |
| `MAX_MCP_OUTPUT_TOKENS` | Maximum number of tokens allowed in MCP tool responses (default: 25000). Tools that declare [`anthropic/maxResultSizeChars`](/docs/en/mcp#raise-the-limit-for-a-specific-tool) use that character limit for text content instead, but image content from those tools is still subject to this variable. A successful text result longer than 50,000 characters from a tool without that annotation is [saved to a file](/docs/en/mcp#mcp-output-limits-and-warnings) regardless of this variable |
| `MAX_STRUCTURED_OUTPUT_RETRIES` | Number of attempts Claude Code allows when the model's response fails validation against the [`--json-schema`](/docs/en/cli-reference#cli-flags) in non-interactive mode with the `-p` flag; after that many failed attempts with no valid output, the run fails. The same cap applies when a [workflow](/docs/en/workflows) subagent's structured output fails validation. Defaults to 5, a first attempt plus four retries |
| `MAX_THINKING_TOKENS` | Fixed token budget for [extended thinking](https://platform.claude.com/docs/en/build-with-claude/extended-thinking) on models that aren't using [adaptive reasoning](/docs/en/model-config#adaptive-reasoning-and-fixed-thinking-budgets). Claude Code keeps the budget between 1,024 and one token below the request's max output tokens, and uses that upper limit when you leave this unset. See `CLAUDE_CODE_MAX_OUTPUT_TOKENS` for how max output tokens are set. Set to `0` to turn thinking off on the Anthropic API for [models that allow it](/docs/en/model-config#where-you-cant-turn-thinking-off) |
| `MCP_CLIENT_SECRET` | OAuth client secret for MCP servers that require [pre-configured credentials](/docs/en/mcp#use-pre-configured-oauth-credentials). Avoids the interactive prompt when adding a server with `--client-secret` |
| `MCP_CONNECTION_NONBLOCKING` | Set to `0` to make a [non-interactive](/docs/en/headless) session wait for MCP servers at startup, as [Make startup wait for servers](/docs/en/agent-sdk/mcp#make-startup-wait-for-servers) describes. In non-interactive mode (`-p`) without `--input-format stream-json`, Claude Code also waits for still-pending servers before the first turn regardless of this variable. When you pass [`--mcp-config`](/docs/en/cli-reference#cli-flags) explicitly, that wait has a longer deadline; see that flag's entry for the cached-server exception |
| `MCP_CONNECT_TIMEOUT_MS` | How long [blocking MCP startup](/docs/en/agent-sdk/mcp#make-startup-wait-for-servers) waits in a non-interactive session, in milliseconds, for the connection batch before snapshotting the tool list (default: 5000). Applies when `MCP_CONNECTION_NONBLOCKING=0` or for servers marked [`alwaysLoad: true`](/docs/en/mcp#exempt-a-server-from-deferral) |
| `MCP_DISCOVERY_CACHE` | Turns the [MCP discovery cache](/docs/en/mcp#server-status-detail) on or off. With the cache on, a remote HTTP or SSE server you've used before can show the [`cached` status](/docs/en/mcp#server-status-detail). The cache is off by default unless a gradual rollout has enabled it for your account. Set to `1` to turn it on, or `0` to keep it off. The `cached` status requires Claude Code v2.1.221 or later |
| `MCP_DISCOVERY_CACHE_MAX_STALE_S` | Maximum age, in seconds, of a [discovery-cache](/docs/en/mcp#server-status-detail) entry (default: 14400, or 4 hours). At a start where the entry is older than that, Claude Code discards it and connects the server at startup, as it does with the cache off. Claude Code caps the value at 7 days. Before v2.1.238, the default was 86400, or 24 hours, and Claude Code didn't cap the value |
| `MCP_DISCOVERY_CACHE_STRIKES` | At a start where a [discovery-cache](/docs/en/mcp#server-status-detail) entry is older than `MCP_DISCOVERY_CACHE_TTL_S`, Claude Code refreshes it in the background. This variable sets how many refreshes in a row can fail before Claude Code discards the entry and connects the server at the next start instead (default: 1). Raise it if your network connection drops occasionally, so that one failed refresh doesn't discard the entry. Requires Claude Code v2.1.238 or later |
| `MCP_DISCOVERY_CACHE_TTL_S` | Seconds for which Claude Code uses a [discovery-cache](/docs/en/mcp#server-status-detail) entry without refreshing it (default: 900). At a start where the entry is older than that, Claude Code still uses it but refreshes it in the background. Once the entry is older than `MCP_DISCOVERY_CACHE_MAX_STALE_S`, Claude Code discards it instead. Claude Code caps the value at `MCP_DISCOVERY_CACHE_MAX_STALE_S`, which is 4 hours by default |
| `MCP_OAUTH_CALLBACK_PORT` | Fixed port for the OAuth redirect callback, as an alternative to `--callback-port` when adding an MCP server with [pre-configured credentials](/docs/en/mcp#use-pre-configured-oauth-credentials) |
| `MCP_PROTOCOL_NEGOTIATION` | On the [v2 MCP client runtime](/docs/en/mcp#mcp-client-runtimes) outside [compatibility mode](/docs/en/mcp#compatibility-mode), controls whether Claude Code probes servers for MCP protocol revision 2026-07-28. Set `legacy` to turn the probe off, or `auto` to probe the server kinds that support it. Unset, Claude Code probes them but can [skip some servers](/docs/en/mcp#mcp-client-runtimes) |
| `MCP_REMOTE_SERVER_CONNECTION_BATCH_SIZE` | Maximum number of remote MCP servers (HTTP/SSE) to connect in parallel during startup (default: 20) |
| `MCP_SDK_GENERATION` | Set `v1` to keep every MCP server on the earlier handshake, without MCP tasks and with weaker MCP OAuth sign-in checks. See [compatibility mode](/docs/en/mcp#compatibility-mode). Claude Code reads the value once per process |
| `MCP_SERVER_CONNECTION_BATCH_SIZE` | Maximum number of local MCP servers (stdio) to connect in parallel during startup (default: 3) |
| `MCP_TIMEOUT` | Timeout in milliseconds for MCP server startup (default: 30000, or 30 seconds) |
| `MCP_TOOL_TIMEOUT` | Timeout in milliseconds for MCP tool execution (default: 100000000, about 28 hours). For an HTTP, SSE, or claude.ai connector server, each request also times out after 60 seconds by default; set this variable, or the per-server `timeout`, above 60000 to raise that per-request limit. A lower value still shortens the overall tool-execution timeout but leaves the per-request limit at 60 seconds. Stdio and WebSocket servers have no per-request timer. A per-server `timeout` field in `.mcp.json` overrides this for that server. A per-server `timeout` of at least 1000 also sets the minimum idle window for that server's tool calls, so `CLAUDE_CODE_MCP_TOOL_IDLE_TIMEOUT` never aborts them sooner; this floor requires Claude Code v2.1.203 or later. For the env variable, values below 1000 are floored to one second; for the per-server field, values below 1000 are ignored |
| `NO_PROXY` | List of domains and IPs to which requests will be directly issued, bypassing proxy |
| `OTEL_ATTRIBUTE_VALUE_LENGTH_LIMIT` | Standard OpenTelemetry SDK limit on attribute value length. Claude Code caps content-bearing telemetry attributes at the smaller of this and `CLAUDE_CODE_OTEL_CONTENT_MAX_LENGTH`, so the truncation marker stays within the SDK limit. Claude Code reads the `OTEL_LOGRECORD_ATTRIBUTE_VALUE_LENGTH_LIMIT` and `OTEL_SPAN_ATTRIBUTE_VALUE_LENGTH_LIMIT` variants the same way, and the smallest set value applies to all signals. Requires Claude Code v2.1.214 or later. See [Monitoring](/docs/en/monitoring-usage#common-configuration-variables) |
| `OTEL_LOG_ASSISTANT_RESPONSES` | Set to `1` to include the model's response text on `assistant_response` OpenTelemetry log events. When unset, Claude Code uses the value of `OTEL_LOG_USER_PROMPTS` instead. Set to `0` to keep responses redacted even when `OTEL_LOG_USER_PROMPTS` is set. Set it in your shell, user settings, or managed settings. Ignored in [project and local settings](/docs/en/settings-reference#variables-claude-code-ignores-in-env). See [Monitoring](/docs/en/monitoring-usage#assistant-response-event) |
| `OTEL_LOG_MANAGED_SETTINGS` | Set to `1` to add the redacted managed settings, and a SHA-256 digest of the settings before redaction, to `managed_settings_resolved` OpenTelemetry log events. Disabled by default. Set it in your shell, user settings, or managed settings; a value in project or local settings doesn't turn it on. Requires Claude Code v2.1.274 or later. See [Monitoring](/docs/en/monitoring-usage#managed-settings-resolved-event) |
| `OTEL_LOG_RAW_API_BODIES` | Emit Anthropic Messages API request and response JSON as `api_request_body` / `api_response_body` log events. Set to `1` for inline bodies truncated at the [content limit](/docs/en/monitoring-usage#common-configuration-variables), or `file:<dir>` to write untruncated bodies to disk and emit a `body_ref` path instead. Disabled by default; bodies can include the entire conversation history. Set it in your shell, user settings, or managed settings. Ignored in [project and local settings](/docs/en/settings-reference#variables-claude-code-ignores-in-env). See [Monitoring](/docs/en/monitoring-usage#api-request-body-event) |
| `OTEL_LOG_TOOL_CONTENT` | Set to `1` to include tool content in the `tool.output` OpenTelemetry span event. Span attributes carry tool content under [their own gates](/docs/en/monitoring-usage#new-context-gates). Requires [tracing](/docs/en/monitoring-usage#traces-beta). Disabled by default to protect sensitive data. Set it in your shell, user settings, or managed settings. Ignored in [project and local settings](/docs/en/settings-reference#variables-claude-code-ignores-in-env), apart from the off values that section describes. See [Monitoring](/docs/en/monitoring-usage#tool-output-span-event) |
| `OTEL_LOG_TOOL_DETAILS` | Set to `1` to include tool input arguments, MCP server names, user-authored workflow names, and raw tool error strings in [OpenTelemetry traces and logs](/docs/en/monitoring-usage). Some [span attributes](/docs/en/monitoring-usage#span-attributes), such as `tool_name`, carry MCP server and tool names either way. See [other details it adds](/docs/en/monitoring-usage#security-and-privacy). Set to `0` to hide [third-party plugin and skill names](/docs/en/monitoring-usage#cost-counter) that can appear when unset. Ignored in project and local settings, except [off values](/docs/en/settings-reference#variables-claude-code-ignores-in-env). |
| `OTEL_LOG_USER_PROMPTS` | Set to `1` to include user prompt text in OpenTelemetry traces and logs. Disabled by default (prompts are redacted). Set it in your shell, user settings, or managed settings. Ignored in [project and local settings](/docs/en/settings-reference#variables-claude-code-ignores-in-env), apart from the off values that section describes. See [Monitoring](/docs/en/monitoring-usage) |
| `OTEL_METRICS_INCLUDE_ACCOUNT_UUID` | Set to `false` to exclude account UUID from metric and event attributes (default: included). See [Monitoring](/docs/en/monitoring-usage#metrics-cardinality-control) |
| `OTEL_METRICS_INCLUDE_ENTRYPOINT` | Set to `true` to include the session entrypoint in metric and event attributes (default: excluded). See [Monitoring](/docs/en/monitoring-usage#metrics-cardinality-control) |
| `OTEL_METRICS_INCLUDE_REPOSITORY` | Set to `true` to tag OpenTelemetry metrics and events with `vcs.*` attributes identifying the session's repository (default: excluded). Requires Claude Code v2.1.269 or later. See [Repository attributes](/docs/en/monitoring-usage#repository-attributes) |
| `OTEL_METRICS_INCLUDE_RESOURCE_ATTRIBUTES` | Claude Code attaches `OTEL_RESOURCE_ATTRIBUTES` keys to metric datapoint labels. Set to `false` to exclude them (default: included). See [Monitoring](/docs/en/monitoring-usage#multi-team-organization-support) |
| `OTEL_METRICS_INCLUDE_SESSION_ID` | Set to `false` to exclude session ID from metric and event attributes (default: included). See [Monitoring](/docs/en/monitoring-usage#metrics-cardinality-control) |
| `OTEL_METRICS_INCLUDE_VERSION` | Set to `true` to include Claude Code version in metric and event attributes (default: excluded). See [Monitoring](/docs/en/monitoring-usage#metrics-cardinality-control) |
| `OTEL_RESOURCE_INCLUDE_HOST` | Set to `1` to add the machine's name and ID to OpenTelemetry resource attributes as `host.name` and `host.id` (default: excluded). Set it in your shell, user settings, or managed settings. Ignored in [project and local settings](/docs/en/settings-reference#variables-claude-code-ignores-in-env). Requires Claude Code v2.1.326 or later. See [Identify the machine a session ran on](/docs/en/monitoring-usage#identify-the-machine-a-session-ran-on) |
| `SLASH_COMMAND_TOOL_CHAR_BUDGET` | Override the character budget for skill metadata shown to the [Skill tool](/docs/en/skills#control-who-invokes-a-skill). The budget scales dynamically at 1% of the context window, with a fallback of 8,000 characters. Legacy name kept for backwards compatibility |
| `TASK_MAX_OUTPUT_LENGTH` | Removed in v2.1.277 and now a no-op, together with the `TaskOutput` tool it sized. Previously set the maximum number of characters of a [background task's](/docs/en/tools-reference#background-commands) output that the `TaskOutput` tool kept. Claude reads a background task's output file with `Read` instead |
| `USE_BUILTIN_RIPGREP` | Set to `0` to use system-installed `rg` instead of `rg` included with Claude Code |
| `VERTEX_REGION_CLAUDE_3_5_HAIKU` | Override region for Claude 3.5 Haiku when using Google Cloud's Agent Platform |
| `VERTEX_REGION_CLAUDE_3_5_SONNET` | Override region for Claude 3.5 Sonnet when using Google Cloud's Agent Platform |
| `VERTEX_REGION_CLAUDE_3_7_SONNET` | Override region for Claude 3.7 Sonnet when using Google Cloud's Agent Platform |
| `VERTEX_REGION_CLAUDE_4_0_OPUS` | Override region for Claude Opus 4 when using Google Cloud's Agent Platform |
| `VERTEX_REGION_CLAUDE_4_0_SONNET` | Override region for Claude Sonnet 4 when using Google Cloud's Agent Platform |
| `VERTEX_REGION_CLAUDE_4_1_OPUS` | Override region for Claude Opus 4.1 when using Google Cloud's Agent Platform |
| `VERTEX_REGION_CLAUDE_4_5_OPUS` | Override region for Claude Opus 4.5 when using Google Cloud's Agent Platform |
| `VERTEX_REGION_CLAUDE_4_5_SONNET` | Override region for Claude Sonnet 4.5 when using Google Cloud's Agent Platform |
| `VERTEX_REGION_CLAUDE_4_6_OPUS` | Override region for Claude Opus 4.6 when using Google Cloud's Agent Platform |
| `VERTEX_REGION_CLAUDE_4_6_SONNET` | Override region for Claude Sonnet 4.6 when using Google Cloud's Agent Platform |
| `VERTEX_REGION_CLAUDE_4_7_OPUS` | Override region for Claude Opus 4.7 when using Google Cloud's Agent Platform |
| `VERTEX_REGION_CLAUDE_4_8_OPUS` | Override region for Claude Opus 4.8 when using Google Cloud's Agent Platform |
| `VERTEX_REGION_CLAUDE_5_5_OPUS` | Override region for Claude Opus 5.5 when using Google Cloud's Agent Platform. Added in v2.1.280 |
| `VERTEX_REGION_CLAUDE_5_5_SONNET` | Override region for Claude Sonnet 5.5 when using Google Cloud's Agent Platform. Added in v2.1.284 |
| `VERTEX_REGION_CLAUDE_5_6_OPUS` | Override region for Claude Opus 5.6 when using Google Cloud's Agent Platform. When unset, `VERTEX_REGION_CLAUDE_5_5_OPUS` applies, unless it's global and you set `CLOUD_ML_REGION`. Added in v2.1.354 |
| `VERTEX_REGION_CLAUDE_5_6_SONNET` | Override region for Claude Sonnet 5.6 when using Google Cloud's Agent Platform. When unset, `VERTEX_REGION_CLAUDE_5_5_SONNET` applies, unless it's global and you set `CLOUD_ML_REGION`. Added in v2.1.354 |
| `VERTEX_REGION_CLAUDE_5_OPUS` | Override region for Claude Opus 5 when using Google Cloud's Agent Platform |
| `VERTEX_REGION_CLAUDE_5_SONNET` | Override region for Claude Sonnet 5 when using Google Cloud's Agent Platform |
| `VERTEX_REGION_CLAUDE_FABLE_5` | Override region for Claude Fable 5 when using Google Cloud's Agent Platform |
| `VERTEX_REGION_CLAUDE_FABLE_5_1` | Override region for Claude Fable 5.1 when using Google Cloud's Agent Platform |
| `VERTEX_REGION_CLAUDE_FABLE_5_2` | Override region for Claude Fable 5.2 when using Google Cloud's Agent Platform. Added in v2.1.321 |
| `VERTEX_REGION_CLAUDE_HAIKU_4_5` | Override region for Claude Haiku 4.5 when using Google Cloud's Agent Platform |
| `VERTEX_REGION_CLAUDE_HAIKU_5_5` | Override region for Claude Haiku 5.5 when using Google Cloud's Agent Platform. Added in v2.1.293 |

Standard OpenTelemetry exporter variables (`OTEL_METRICS_EXPORTER`, `OTEL_LOGS_EXPORTER`, `OTEL_EXPORTER_OTLP_ENDPOINT`, `OTEL_EXPORTER_OTLP_PROTOCOL`, `OTEL_EXPORTER_OTLP_HEADERS`, `OTEL_METRIC_EXPORT_INTERVAL`, `OTEL_RESOURCE_ATTRIBUTES`, and signal-specific variants) are also supported. See [Monitoring](/docs/en/monitoring-usage) for configuration details.

Set `CLAUDE_CODE_ENABLE_TELEMETRY` and the OpenTelemetry variables that turn on export, choose its destination, or capture content in your shell, user settings, or managed settings. Claude Code [ignores them in project and local settings](/docs/en/settings-reference#variables-claude-code-ignores-in-env), apart from the off values that section describes. `OTEL_RESOURCE_ATTRIBUTES` and the export interval, timeout, and compression variables, such as `OTEL_METRIC_EXPORT_INTERVAL`, still apply from project and local settings.

## What the subprocess environment scrub removes

When you set [`CLAUDE_CODE_SUBPROCESS_ENV_SCRUB`](#variables) to `1`, Claude Code removes credentials from the environments of the subprocesses it starts, such as Bash commands, hooks, and stdio MCP servers. This reduces what a prompt injection attack can read. The Claude Code process keeps the credentials for its own API calls.

The scrub recognizes a credential by its variable name or by the shape of its value, so use it as one layer alongside narrow [permission rules](/docs/en/permissions) rather than as the only control.

The table shows what the scrub does to example variables:

| Example variable | What the scrub does |
| :- | :- |
| `ANTHROPIC_API_KEY`, `AWS_SECRET_ACCESS_KEY` | Removes it |
| `NPM_TOKEN`, `DB_PASSWORD` | Removes it, because the name looks like a credential |
| `DATABASE_URL` that contains a password | Removes it, because the value looks like a credential |
| `PIP_INDEX_URL` or `NPM_CONFIG_REGISTRY` that contains a password | Keeps the URL and cuts the username and password from it |
| `CLAUDE_CONFIG_DIR` | Removes it |
| `GITHUB_TOKEN`, `GH_TOKEN`, `GH_ENTERPRISE_TOKEN`, `GITHUB_ENTERPRISE_TOKEN` | Leaves it in place, so that `gh` and scripts that call the GitHub API keep working |
| `HTTP_PROXY`, `HTTPS_PROXY` | Leaves it in place, including a [username and password in the URL](/docs/en/network-config#basic-authentication). The [sandbox](/docs/en/sandbox-setup#network-isolation) can set these variables itself for sandboxed commands |
| `GIT_CONFIG_COUNT`, `GIT_CONFIG_KEY_<n>`, `GIT_CONFIG_VALUE_<n>` | Leaves it in place, whatever it holds |
| A secret whose variable name and value don't look like a credential | Leaves it in place |

Leave the scrub unset if a subprocess needs one of the removed variables. Because the scrub leaves `GITHUB_TOKEN` in place, give a GitHub Actions job the narrowest `permissions` it needs. To remove a GitHub token from the environment that sandboxed Bash commands start with, add a `deny` entry under [`sandbox.credentials`](/docs/en/sandbox-setup#protect-credentials).

A `claude -p` run inside a hook or Bash command doesn't inherit `CLAUDE_CODE_OAUTH_TOKEN`, even with the scrub off. If the run fails with `Not logged in`, set a credential such as `ANTHROPIC_API_KEY` in that hook or command.

On Linux, the scrub also runs Bash subprocesses in an isolated PID namespace so they can't read host process environments through `/proc`. As a side effect, `ps`, `pgrep`, and `kill` can't see or signal host processes.

> [!WARNING]
>
> On Linux and WSL2, the scrub can also turn off the sandbox's list of [credentials hidden by default](/docs/en/sandbox-reference#credentials-hidden-by-default).

Before v2.1.251, the scrub removed `ANTHROPIC_API_KEY` and `AWS_SECRET_ACCESS_KEY` and left the table's other example variables unchanged.

## Features that need feature-flag fetching

Claude Code turns some features on through feature flags it fetches from Anthropic. Claude Code skips that fetch in some sessions, for example:

* A session where you set `CLAUDE_CODE_DISABLE_FEATURE_FLAGS`, `DISABLE_TELEMETRY`, `DO_NOT_TRACK`, or `CLAUDE_CODE_DISABLE_NONESSENTIAL_TRAFFIC`; each variable's row in the [variables table](#variables) says which values turn fetching off
* A session on a [third-party provider](/docs/en/third-party-integrations), such as Amazon Bedrock, Claude Platform on AWS, Google Cloud's Agent Platform, or Microsoft Foundry, unless a host platform that embeds Claude Code sets `CLAUDE_CODE_PROVIDER_MANAGED_BY_HOST`
* A [Claude apps gateway](/docs/en/claude-apps-gateway) session
* A session that the VS Code extension starts while VS Code's telemetry setting is off

With fetching off, you can't:

* Use [Remote Control](/docs/en/remote-control) with `CLAUDE_CODE_DISABLE_NONESSENTIAL_TRAFFIC` or [`CLAUDE_CODE_DISABLE_FEATURE_FLAGS`](#variables) set. For `DISABLE_TELEMETRY` and `DO_NOT_TRACK`, see the [Remote Control requirements](/docs/en/remote-control#requirements)
* [Message sessions beyond this machine](/docs/en/cross-session-messaging#message-sessions-on-other-machines) when [Remote Control](/docs/en/remote-control#requirements) is unavailable. Messaging between sessions on this machine works with fetching off
* Turn on [mobile push notifications](/docs/en/remote-control#mobile-push-notifications) in `/config`
* Run [`claude import` or the `/import` command](/docs/en/cli-reference#cli-commands)
* Have `claude --cloud` [upload your local repository](/docs/en/claude-code-on-the-web#send-local-repositories-without-github)
* Run [`/skill-doctor`](/docs/en/skills#find-unused-skills) or open its report in the `/plugin` **Stats** tab
* Run [`/restart`](/docs/en/commands) on Pro, Max, and Ultra plans
* Use the [effort level keyboard shortcuts](/docs/en/model-config#change-the-effort-level-with-keyboard-shortcuts) with a Claude subscription or Anthropic API key
* Run [`/ship` or `/steward`](/docs/en/ship-command), except with Claude Code v2.1.331 or later on a third-party provider or in a Claude apps gateway session
* Run [`/big-bets`](/docs/en/claude-code-on-the-web#big-bets)
* Run [`/claude-approvals`](/docs/en/commands#all-commands)
* Run [`/eval-builder`](/docs/en/eval-builder)
* Use [computer use](/docs/en/computer-use) from the CLI
* Run [`/access`](/docs/en/commands#all-commands)
* Run [`/project` or `/tags`](/docs/en/commands#all-commands)
* Run [`/notifications`](/docs/en/commands#all-commands) or turn on previews with [`showNotificationPreviews`](/docs/en/settings-reference#shownotificationpreviews)
* [Archive a session](/docs/en/sessions#archive-a-session) from the session picker
* Automatically sync the [skills](/docs/en/skills#where-synced-skills-load) and [plugins](/docs/en/plugins/loading#synced-plugins) enabled for your claude.ai account into your terminal sessions. If you turned fetching off with only `DISABLE_TELEMETRY` or `DO_NOT_TRACK`, you can still sync on v2.1.341 or later. Check the other sync requirements for [skills](/docs/en/skills#where-synced-skills-load) and [plugins](/docs/en/plugins/loading#sign-in-requirements-for-terminal-sync)
* [Save an auto-compact window for cloud sessions](/docs/en/model-config#save-a-window-for-cloud-sessions) from the terminal or VS Code
* Turn on the [You should know mod](/docs/en/interactive-mode#you-should-know-suggestions)
* Run [ultrareview](/docs/en/ultrareview)
* See a plugin's [permissions](/docs/en/plugins/cli-reference#plugin-details) in `claude plugin details`, or the [permissions warning](/docs/en/plugins/security#permissions-warning-after-you-install) when you install or enable one
* Use [channels](/docs/en/channels)
* Send files to a connector with [file transfers](/docs/en/mcp#send-files-to-a-connector) in a local session
* Use [the advisor tool](/docs/en/advisor#requirements), except with Claude Code v2.1.300 or later on Claude Platform on AWS or [Claude Models on Google Cloud (Anthropic managed)](/docs/en/feature-availability#availability-by-model-provider). On the Anthropic API, you can still use it if you set [`CLAUDE_CODE_ENABLE_DEPRECATED_ADVISOR=1`](#variables)
* Use [MCP tasks](/docs/en/mcp#requirements-for-mcp-tasks) outside an interactive terminal session, or from a subagent
* Use [skills from MCP servers](/docs/en/mcp#use-skills-from-mcp-servers), except with Claude Code v2.1.347 or later on a cloud provider where an administrator [turned them on](/docs/en/mcp#mcp-skills-on-cloud-providers)
* Use [MCP events](/docs/en/mcp#mcp-events)
* Run [`claude mcp add --web`](/docs/en/mcp#add-a-connector-from-your-terminal)
* Have Claude read [another organization's public artifact](/docs/en/artifacts#read-an-artifact-shared-with-you)
* Publish a design system as an artifact with `/design-sync`, unless you're on v2.1.334 or later and turned fetching off with `DISABLE_TELEMETRY`, `DO_NOT_TRACK`, or `CLAUDE_CODE_DISABLE_FEATURE_FLAGS`. In that case, check the other [`/design-sync` requirements](/docs/en/artifacts#design-sync-requirements)
* Get the [PowerShell tool](/docs/en/tools-reference#powershell-tool) by default for claude.ai and Console accounts on Windows with Git Bash installed; Claude Code routes shell commands through Git Bash unless you set `CLAUDE_CODE_USE_POWERSHELL_TOOL=1`. On Windows without Git Bash, the tool stays on

### First session after an install or upgrade

In your first session after you install Claude Code, or upgrade to a version that adds a feature, a [flag-gated feature](#features-that-need-feature-flag-fetching) can be missing. The same holds in your first session after Anthropic turns a feature on. When Claude Code fetches its feature flags during that session, it saves them on the machine, so you have the feature the next time you start Claude Code there.

In setups such as these, sessions after the first also start without freshly fetched flags:

* **A clean environment on every run**: if each run starts in a CI container, or any other environment without the flags an earlier session saved, every run is a first session
* **A gateway token with no API key**: if you authenticate with `ANTHROPIC_AUTH_TOKEN` and no API key, and `ANTHROPIC_BASE_URL` points at a host other than Anthropic's, such as an [LLM gateway](/docs/en/llm-gateway), Claude Code has no credential to fetch the flags with

## See also

* [Settings](/docs/en/settings): all `settings.json` configuration, including the `env` key
* [CLI reference](/docs/en/cli-reference): launch-time flags
* [Network configuration](/docs/en/network-config): proxy and TLS setup
* [Monitoring](/docs/en/monitoring-usage): OpenTelemetry configuration