# Speed up responses with fast mode
Source: https://code.claude.com/docs/en/fast-mode

Get faster Opus and Fable responses in Claude Code by toggling fast mode with `/fast`.

> [!NOTE]
>
> Fast mode for Claude Fable 5.2 and Claude Opus 5.5 is available. Fast mode for Claude Opus 5 is in [research preview](#research-preview).

Fast mode is a high-speed configuration for supported models, making the model up to 2.5x faster at a higher cost per token. Toggle it on with `/fast` when you need speed for interactive work such as rapid iteration or live debugging, and toggle it off when cost matters more than latency.

On the Anthropic API, fast mode is supported on Fable 5.2, Opus 5.5, and Opus 5. It isn't generally available for [Opus 5.6](#opus-5-6-and-fast-mode). On subscription plans, fast mode bills to usage credits only. See [Requirements](#requirements) and [pricing](#understand-the-cost-tradeoff).

> [!WARNING]
>
> Fast mode for Opus 4.8 was deprecated on October 30, 2026, and removed on November 30, 2026. If Opus 4.8 is still your model with fast mode on, the API rejects your requests. Switch to Opus 5.5 or turn fast mode off in your session:
>
> * **To keep fast mode**: run [`/model claude-opus-5-5`](/docs/en/model-config#setting-your-model) to switch to Opus 5.5, which requires Claude Code v2.1.280 or later. If a new session still starts on Opus 4.8, see [A new session starts on a different model than you picked](/docs/en/model-config#a-new-session-starts-on-a-different-model-than-you-picked).
> * **To stay on Opus 4.8 at standard speed**: run [`/fast off`](/docs/en/commands#all-commands)

## Toggle fast mode

On Google Cloud, `/fast` and the `fastMode` setting work differently, so follow the section for [Agent Platform](#use-fast-mode-on-agent-platform) or [Claude Models on Google Cloud (Anthropic managed)](#use-fast-mode-on-claude-models-on-google-cloud-anthropic-managed) instead.

Toggle fast mode in any of these ways:

* Run `/fast`, press Space to toggle on or off, then press Enter to confirm
* In the [VS Code extension](/docs/en/vs-code), use the **Toggle fast mode** command
* On a model that supports fast mode, set `"fastMode": true` in your [user settings file](/docs/en/settings). On Fable 5.2, that setting alone has no effect until you run `/fast` while using Fable 5.2.

By default on the Anthropic API, fast mode you turn on in an interactive session persists across sessions on a supported model. On Fable 5.2, fast mode persists only if you [turned it on while using Fable 5.2](#switch-models-while-fast-mode-is-on). You can configure fast mode to reset each session. See [require per-session opt-in](#require-per-session-opt-in) for details.

To use `/fast` in [non-interactive mode](/docs/en/headless) outside a [cloud session](#use-fast-mode-in-cloud-sessions), start the session with fast mode in its [`--settings`](/docs/en/cli-reference#cli-flags) value. If you then toggle fast mode, the change affects that session only.

This example runs one prompt on Opus 5.5 in fast mode:

```bash theme={null}
claude -p "Summarize this project" --model claude-opus-5-5 --settings '{"fastMode": true}'
```

For the best cost efficiency, enable fast mode at the start of a session rather than switching mid-conversation. See [understand the cost tradeoff](#understand-the-cost-tradeoff) for details.

When you enable fast mode with `/fast`:

* On the Anthropic API, Claude Code switches you from most models without fast mode to Opus 5.5 by default
* You'll see a confirmation message: "Fast mode ON"
* A small `↯` icon appears next to the prompt while fast mode is active

When you disable fast mode with `/fast` again, you remain on your current model. To switch to a different model, use `/model`.

### Toggle fast mode while Claude is working

You can turn fast mode off or on with `/fast` while Claude is working:

* **Off**: the running turn and any running [subagents](/docs/en/sub-agents) or [in-process teammates](/docs/en/agent-teams#choose-a-display-mode) use standard speed from their next request to the model. Before v2.1.354, the running turn and its subagents could finish in fast mode.
* **On**: if the running turn started at standard speed, fast mode takes effect from your next turn.
* **Back on**: when you turn fast mode back on during a turn that started in fast mode, that turn returns to fast mode from its next request.

If Claude Code also [switches your model](#toggle-fast-mode) when you turn fast mode on, it uses the new model from its next request in the running turn.

### Switch models while fast mode is on

Fast mode follows your model switches:

* **Switch away**: when you switch to most unsupported models, such as Opus 4.7, fast mode turns off.
* **Switch back**: if fast mode turned off, it comes back on a supported Opus model when your saved preference is on. With [per-session opt-in](#require-per-session-opt-in), run `/fast` instead.
* **Switch to Opus 4.8 on the Anthropic API**: requests fail while fast mode is on. Fast mode stays on through the switch, or comes back when your saved preference is on and [per-session opt-in](#require-per-session-opt-in) isn't set. To use Opus 4.8 at standard speed, run `/fast off`.
* **Switch to Fable 5.2**: fast mode turns off unless you turned it on while using Fable 5.2. To turn it on, run `/fast` on Fable 5.2. Unless you've set [per-session opt-in](#require-per-session-opt-in), that choice lasts across sessions on the Anthropic API until you turn fast mode off or turn it on with another model.

### Opus 5.6 and fast mode

On the Anthropic API, including subscription plans, fast mode isn't generally available for Opus 5.6. With fast mode on, Claude Code uses Opus 5.5 where it can:

* **New sessions**: terminal, VS Code, and Agent SDK sessions start on Opus 5.5 at fast mode pricing until you select Opus 5.6. This applies when your account's [default model](/docs/en/model-config#default-model-setting) or your saved `opus` alias would start you on Opus 5.6.
* **If you select Opus 5.6**: it runs at standard speed, even though `/fast` shows **ON**. To return to fast mode, run `/model claude-opus-5-5`.
* **[Background sessions](/docs/en/agent-view)**: these don't switch to Opus 5.5, so Opus 5.6 runs at standard speed.

After a [flagged request](/docs/en/model-config#automatic-model-fallback), Claude Code can move your session from Opus 5.6 to a model with fast mode, such as Opus 5. If fast mode is on, later turns can then be billed at fast mode pricing.

### Use fast mode in cloud sessions

Fast mode works in [cloud sessions](/docs/en/claude-code-on-the-web) when it's available on your account, whether the session runs on Anthropic-managed infrastructure or a [self-hosted runner](/docs/en/self-hosted-environments) on the Anthropic API. Requires Claude Code v2.1.271 or later in the session's environment.

Type `/fast on` in the session to turn fast mode on. It stays on for that session only and isn't saved as your default. The [requirements](#requirements) apply in cloud sessions too.

In the browser at [claude.ai/code](https://claude.ai/code), you can also turn fast mode on and off from the model menu on the message box. The menu shows the switch when your plan includes fast mode and the selected model supports it.

## Understand the cost tradeoff

Fast mode has higher per-token pricing than standard speed. For Anthropic's rate on each model, see [Fast mode pricing](https://platform.claude.com/docs/en/about-claude/pricing#fast-mode-pricing). Fast mode pricing is flat across the full 1M token context window.

> [!NOTE]
>
> The first time you enable fast mode in a conversation, the conversation so far is billed as a [cache write](https://platform.claude.com/docs/en/about-claude/pricing#prompt-caching) at fast mode pricing. The charge is smallest at the start. Part or all of the conversation is billed again on each later switch, because fast mode and standard speed keep [separate caches](/docs/en/prompt-caching#turning-on-fast-mode).

### See where fast mode spend appears

You see fast mode spend in a different place depending on how you signed in, so first run [`/status`](/docs/en/commands#all-commands) to check. If it shows a `Login method` row such as `Claude Max account`, you signed in with a Claude subscription. If it shows an `API key` row instead, your requests bill to a Claude Console organization.

* **Pro, Max, and Ultra**: you pay for fast mode from your usage credits. Go to [**Settings > Usage**](https://claude.ai/settings/usage) on claude.ai, where the **Usage credits** section shows how much you've spent in usage credits this month. That figure includes fast mode but doesn't break it out separately.
* **Team and Enterprise**: your organization pays for your fast mode usage from its usage credits. To see your own usage-credits spend, run [`/usage`](/docs/en/costs#check-your-usage-credits-spend). For where your organization sees that spend, see [Claude for Teams and Enterprise](/docs/en/costs#claude-for-teams-and-enterprise).
* **Claude Console**: your organization pays for fast mode with the rest of its API usage. On the Console [Usage](https://platform.claude.com/usage) and [Cost](https://platform.claude.com/cost) pages, select **Speed** in the **Group by** menu to separate fast mode from standard-speed usage. You see that option only when the selected date range includes fast mode usage.

## Decide when to use fast mode

Fast mode is best for interactive work where response latency matters more than cost:

* Rapid iteration on code changes
* Live debugging sessions
* Time-sensitive work with tight deadlines

Standard mode is better for:

* Long autonomous tasks where speed matters less
* Batch processing or CI/CD pipelines
* Cost-sensitive workloads

### Fast mode vs effort level

Fast mode and effort level both affect response speed, but differently:

| Setting | Effect |
| - | - |
| **Fast mode** | Same model quality, lower latency, higher cost |
| **Lower effort level** | Less thinking time, faster responses, potentially lower quality on complex tasks |

You can combine both: use fast mode with a lower [effort level](/docs/en/model-config#adjust-effort-level) for maximum speed on straightforward tasks.

## Requirements

Fast mode requires all of the following:

* **Supported provider**: fast mode is available through the Anthropic Console API, for Claude subscription plans using usage credits, and on Google Cloud. For the conditions on Google Cloud, see [Agent Platform](#use-fast-mode-on-agent-platform) or [Claude Models on Google Cloud (Anthropic managed)](#use-fast-mode-on-claude-models-on-google-cloud-anthropic-managed).

  Fast mode is not available on Amazon Bedrock, Microsoft Foundry, or Claude Platform on AWS, where `/fast` reports "Fast mode is not available on this provider". Console organizations must also have [fast mode access provisioned](#enable-fast-mode-for-your-organization) to use it with Opus 5.
* **Usage credits turned on for subscription plans**: on a Pro, Max, Ultra, Team, or Enterprise plan, your account must have [usage credits](/docs/en/costs#add-usage-credits-to-your-subscription) turned on, which allows billing beyond your plan's included usage. Until they're on, `/fast` reports "Fast mode requires usage credits". To turn them on, follow the step for your plan:
  * On Pro, Max, and Ultra, turn them on in the **Usage credits** section of [**Settings > Usage**](https://claude.ai/settings/usage) on claude.ai, or run `/usage-credits` to open that page.
  * On Team and Enterprise, a member with billing access turns them on for the organization at [**Organization settings > Usage**](https://claude.ai/admin-settings/usage), and a member without it runs `/usage-credits` to send the organization's admins a request.

> [!NOTE]
>
> Fast mode usage draws directly from usage credits, even if you have remaining usage on your plan.

* **Paid Console organization**: Claude Console accounts don't use usage credits, and your organization pays for fast mode per token with the rest of its API usage. On the Console's free Evaluation plan, `/fast` shows "Fast mode unavailable during evaluation. Please purchase credits." To clear it, purchase credits in your [Console billing settings](https://platform.claude.com/settings/billing).

  Fast mode with Fable 5.2 or Opus 5.5 also depends on your organization's [usage tier](https://platform.claude.com/docs/en/api/rate-limits).
* **Owner enablement for Team and Enterprise**: fast mode is disabled by default for Team and Enterprise organizations. An Owner must explicitly [enable fast mode](#enable-fast-mode-for-your-organization) before users can access it.

> [!NOTE]
>
> Four organization settings can block turning fast mode on with `/fast`:
>
> * **Fast mode not enabled**: if fast mode hasn't been enabled for your organization, turning fast mode on with `/fast` shows "Fast mode has been disabled by your organization."
> * **Fast mode turned off by managed settings**: if your organization deploys [managed settings](/docs/en/managed-settings) that set [`fastMode: false`](/docs/en/settings-reference#fastmode), turning fast mode on with `/fast` shows the same "Fast mode has been disabled by your organization" message.
> * **Per-session opt-in required**: managed settings that set [`fastModePerSessionOptIn: true`](#require-per-session-opt-in) refuse `/fast on` with the same message everywhere except an interactive terminal session.
> * **Fast-mode model not allowed**: if your organization's [`availableModels`](/docs/en/model-config#restrict-model-selection) allowlist excludes the model `/fast` switches to, turning it on is refused with "is not in your organization's allowed models". In a session already running on an allowed model that supports fast mode, `/fast` instead enables fast mode on your current model without switching models.

### Enable fast mode for your organization

Where you enable fast mode depends on which product your organization uses:

* **Console** (API customers): an admin enables it at [**Capabilities > Claude Code**](https://platform.claude.com/settings/claude-code)
* **Claude AI** (Team and Enterprise): an Owner enables it at [**Organization settings > Claude Code**](https://claude.ai/admin-settings/claude-code)

Console organizations that use Claude Opus 5 also need provisioned access, as described in [fast mode on the Claude API](https://platform.claude.com/docs/en/build-with-claude/fast-mode). Until your organization has that access, fast mode requests on Opus 5 hit the [fast mode rate limit](#handle-rate-limits) and fall back to standard speed.

Another option to disable fast mode entirely is to set `CLAUDE_CODE_DISABLE_FAST_MODE=1`. See [Environment variables](/docs/en/env-vars).

### Use fast mode on Agent Platform

On [Google Cloud's Agent Platform](/docs/en/google-vertex-ai), you can turn fast mode on for Opus 5.6 and Fable 5.2. Requires Claude Code v2.1.322 or later for Fable 5.2, and v2.1.354 or later for Opus 5.6. In the Code tab of [Claude Desktop](/docs/en/desktop), Opus 5.6 runs at standard speed on this provider.

To use fast mode, run Opus 5.6 or Fable 5.2 in the global [region](/docs/en/google-vertex-ai#region-configuration) or the US or EU multi-region. In another region, `/fast` shows a message containing `Fast mode needs Vertex region`, and non-interactive sessions run at standard speed.

Set the region in your shell before you start Claude Code, for example to `global` for both models:

```bash theme={null}
export VERTEX_REGION_CLAUDE_5_6_OPUS=global
export VERTEX_REGION_CLAUDE_FABLE_5_2=global
```

Then turn fast mode on:

* **In an interactive session**: run `/fast` in each session. In the terminal, select Opus 5.6 or Fable 5.2 in `/model` first. From a model without fast mode on Agent Platform, `/fast` switches you to one of the two.
* **In [non-interactive mode](/docs/en/headless)**: pass Opus 5.6 or Fable 5.2 as [`--model`](/docs/en/cli-reference#cli-flags) and fast mode in [`--settings`](/docs/en/cli-reference#cli-flags), for example:

  ```bash theme={null}
  claude -p "Summarize this project" --model claude-fable-5-2 --settings '{"fastMode": true}'
  ```

On Agent Platform, `"fastMode": true` in your user, project, local, or managed settings has no effect.

If Agent Platform refuses fast mode, Claude Code falls back to standard speed. An interactive session then shows one of these terminal messages:

* `Using standard speed on <model> · fast mode wasn't available`: run `/fast on` to try fast mode again
* `Fast mode paused: your cloud provider refused a fast request · trying again in 30m`: Agent Platform answered a fast mode request with a 403 or 404 error. To try sooner, run `/fast on`. Requires Claude Code v2.1.323 or later.

### Use fast mode on Claude Models on Google Cloud (Anthropic managed)

On [Claude Models on Google Cloud (Anthropic managed)](/docs/en/claude-models-on-google-cloud-anthropic-managed), you can turn fast mode on for Opus 5.5 and later and for Fable 5.2. Requires Claude Code v2.1.352 or later. For Opus 5.6, use v2.1.354 or later. For rates, see [fast mode pricing](https://platform.claude.com/docs/en/about-claude/pricing#fast-mode-pricing). On this provider, fast mode isn't available in the Code tab of [Claude Desktop](/docs/en/desktop).

You can turn fast mode on in the following ways:

* **In an interactive session**: run `/fast` in each session. It switches you to Opus 5.5 from a model without fast mode on this provider.
* **In [non-interactive mode](/docs/en/headless)**: pass Opus 5.5 or later, or Fable 5.2, as [`--model`](/docs/en/cli-reference#cli-flags) and fast mode in [`--settings`](/docs/en/cli-reference#cli-flags), for example:

  ```bash theme={null}
  claude -p "Summarize this project" --model claude-opus-5-5 --settings '{"fastMode": true}'
  ```

On this provider, Claude Code ignores `"fastMode": true` when it's saved in your user, project, local, or managed settings.

If you see one of these terminal messages, with your model's name in the first, your session fell back to standard speed:

* `Using standard speed on Opus 5.5 · fast mode wasn't available`: run `/fast on` to try fast mode again
* `Fast mode paused: your cloud provider refused a fast request · trying again in 30m`: a fast mode request failed with a 403 or 404 error. To try sooner, run `/fast on`.

### Use fast mode behind proxies and LLM gateways

Before offering fast mode on the Anthropic API, Claude Code checks your organization's fast mode availability with a request directly to `api.anthropic.com`. The check doesn't follow [`ANTHROPIC_BASE_URL`](/docs/en/llm-gateway-connect#set-the-base-url-and-credential), so on a network that routes Claude traffic through an [LLM gateway](/docs/en/llm-gateway) and blocks direct egress to `api.anthropic.com`, the check fails even though inference requests work.

The check does use a configured [HTTP proxy](/docs/en/network-config#proxy-configuration), so a network block fails the check only where `api.anthropic.com` is unreachable even through the proxy. If your organization has fast mode enabled and `/fast` says otherwise, find the message it shows among these cases.

#### Fast mode unavailable due to network connectivity issues

The availability check failed, for example because your network blocks `api.anthropic.com`, and requests run at standard speed. A check that succeeded in the past keeps working from its cached result, so a blocked check mostly affects new installations.

To restore fast mode, allowlist direct egress to `api.anthropic.com`, or set `CLAUDE_CODE_SKIP_FAST_MODE_NETWORK_ERRORS=1`, which treats a failed check as available and still honors a "disabled by your organization" response.

#### Fast mode is currently unavailable

Behind a gateway, check for these configurations, in which Claude Code doesn't send the availability check and has no earlier successful check cached:

* You point `ANTHROPIC_BASE_URL` at your gateway and set [`ANTHROPIC_API_KEY`](/docs/en/llm-gateway-connect#set-the-base-url-and-credential) to a gateway-issued key that isn't in the format of an Anthropic API key.
* You set [`CLAUDE_CODE_DISABLE_NONESSENTIAL_TRAFFIC`](/docs/en/env-vars), so Claude Code skips the check.

To restore fast mode in either configuration, set `CLAUDE_CODE_SKIP_FAST_MODE_NETWORK_ERRORS=1`.

#### Fast mode has been disabled by your organization

Behind a gateway, you can see this message even when your organization has fast mode enabled, in either of these configurations:

* You authenticate with [`ANTHROPIC_AUTH_TOKEN`](/docs/en/llm-gateway-connect#set-the-base-url-and-credential) alone, with no claude.ai login, no API key, and no cached successful check. Claude Code then treats fast mode as disabled by your organization without sending the request.
* A proxy intercepts the check and answers with its own page, for example a TLS-inspecting proxy returning an HTTP 200 block page. Claude Code reads that page as a response saying your organization has fast mode disabled.

In both cases, set `CLAUDE_CODE_SKIP_FAST_MODE_ORG_CHECK=1`, which skips the check entirely, rather than `CLAUDE_CODE_SKIP_FAST_MODE_NETWORK_ERRORS`, which doesn't apply to either.

> [!NOTE]
>
> The `CLAUDE_CODE_SKIP_FAST_MODE_ORG_CHECK` and `CLAUDE_CODE_SKIP_FAST_MODE_NETWORK_ERRORS` variables change only the client-side availability check. If the API rejects a fast mode request because your organization has fast mode disabled, Claude Code retries the request at standard speed and turns fast mode off. `/fast` then reports that your organization has disabled fast mode.

### Require per-session opt-in

By default on the Anthropic API, fast mode a user turns on in an interactive session persists across sessions on a supported model. On Fable 5.2, fast mode persists only if the user [turned it on while using Fable 5.2](#switch-models-while-fast-mode-is-on).

To make every session start with fast mode off, set `fastModePerSessionOptIn` to `true` in any [settings file](/docs/en/settings#where-settings-live). Users then enable it with `/fast` in each session. Owners on [Team](https://claude.com/pricing?utm_source=claude_code\&utm_medium=docs\&utm_content=fast_mode_teams#team-&-enterprise) or [Enterprise](https://anthropic.com/contact-sales?utm_source=claude_code\&utm_medium=docs\&utm_content=fast_mode_enterprise) plans can deploy it organization-wide through [server-managed settings](/docs/en/server-managed-settings).

```json theme={null}
{
  "fastModePerSessionOptIn": true
}
```

This is useful for controlling costs in organizations where users run multiple concurrent sessions. The user's fast mode preference is still saved, so removing this setting restores the default persistent behavior.

When managed settings set the key, `/fast on` works only in an interactive terminal session. Everywhere else, including [non-interactive mode](/docs/en/headless), the [VS Code extension](/docs/en/vs-code), and [cloud sessions](#use-fast-mode-in-cloud-sessions), it's refused with a message that your organization has disabled fast mode.

## Handle rate limits

Fast mode has separate rate limits from standard speed; for Console organizations, the Claude Platform's [rate limits](https://platform.claude.com/docs/en/api/rate-limits) page describes them. When you hit the fast mode rate limit:

1. Fast mode automatically falls back to standard speed
2. The `↯` icon turns gray to indicate cooldown
3. You continue working at standard speed and pricing
4. When the cooldown expires, fast mode automatically re-enables

To disable fast mode manually instead of waiting for cooldown, run `/fast` again.

If you run out of usage credits mid-session, Claude Code retries each rejected fast mode request at standard speed and pricing, so you keep working, and there is no cooldown. How you see the rejection depends on the session type:

* In an interactive session, Claude Code shows a "Fast mode disabled · Out of usage credits" notification and turns fast mode off. Your saved fast mode preference doesn't change; run `/fast` to turn fast mode back on.
* In [non-interactive mode](/docs/en/headless) with `--output-format stream-json`, and through the Agent SDK, Claude Code emits the same text on the message stream as a `system` message with subtype `notification`. The message arrives once per turn while you're out of usage credits. Fast mode stays on.

## Research preview

Fast mode for Claude Opus 5 is a research preview feature, which means:

* The feature may change based on feedback
* Availability and pricing are subject to change
* The underlying API configuration may evolve

Report issues or feedback through Anthropic support.

## See also

* [Model configuration](/docs/en/model-config): switch models and adjust effort levels
* [Manage costs effectively](/docs/en/costs): track token usage and reduce costs
* [Status line configuration](/docs/en/statusline): display model and context information