# Fullscreen rendering
Source: https://code.claude.com/docs/en/fullscreen

Enable a smoother, flicker-free rendering mode with mouse support and stable memory usage in long conversations.

> [!NOTE]
>
> Fullscreen rendering is a [research preview](#research-preview). Whether you [start in fullscreen or in the classic renderer](#fullscreen-by-default) depends on your setup. Run `/tui fullscreen` or `/tui default` to switch in your current conversation. Behavior may change based on feedback.

Fullscreen rendering is an alternative rendering path for the Claude Code CLI that eliminates flicker, keeps memory usage flat in long conversations, and adds mouse support. It draws the interface on the terminal's alternate screen buffer, like `vim` or `htop`, and only renders messages that are currently visible. This reduces the amount of data sent to your terminal on each update.

The difference is most noticeable in terminal emulators where rendering throughput is the bottleneck, such as the VS Code integrated terminal, tmux, and iTerm2. If your terminal scroll position jumps to the top while Claude is working, or the screen flashes as tool output streams in, this mode addresses those.

## Enable fullscreen rendering

Run `/tui fullscreen` inside any Claude Code conversation. The CLI saves the [`tui` setting](/docs/en/settings-reference#tui) and relaunches into fullscreen. Run `/tui default` to switch back to the classic renderer, or `/tui` with no argument to print which renderer is active.

In [screen reader mode](/docs/en/accessibility), Claude Code always uses the classic renderer except in attached [background sessions](/docs/en/agent-view), which still render fullscreen. If you run `/tui fullscreen` in any other session, Claude Code prints an explanation instead of switching and doesn't change the saved `tui` setting.

Claude Code carries these into the relaunched session:

* The conversation as it appears on screen. After a [`/rewind`](/docs/en/checkpointing#rewind-and-summarize), that means:
  * If you rewound earlier in the session, Claude Code relaunches from the rewound point, not from the longer transcript saved on disk. For example, if you rewound past your last three messages, the relaunched session opens without them
  * If you rewound to before your first message, Claude Code relaunches with an empty conversation
* Your [permission mode](/docs/en/permission-modes) and [effort level](/docs/en/model-config#adjust-effort-level)
* The model you last picked with [`/model`](/docs/en/model-config#setting-your-model)
* Rules you passed with [`--allowed-tools` or `--disallowed-tools`](/docs/en/cli-reference#cli-flags), and your `--agent`, `--agents`, `--append-system-prompt`, and `--system-prompt-snapshot` flags
* A `--chrome` or `--no-chrome` flag you launched with, so [Chrome integration](/docs/en/chrome) stays on or off as you chose for this session

Claude Code declines to relaunch if the session has a restriction it can't pass to the restarted process. Restrictions it can't pass include:

* Launch flags such as a [`--system-prompt`](/docs/en/cli-reference#cli-flags) replacement, a [`--tools`](/docs/en/cli-reference#cli-flags) allowlist, or [`--setting-sources`](/docs/en/cli-reference#cli-flags)
* Deny or ask rules that a [hook or SDK permission update](/docs/en/hooks#permission-update-entries) added for this session only

In that case Claude Code prints [`Cannot switch renderers in this session`](/docs/en/errors#cannot-switch-renderers-in-this-session) with the reasons. It doesn't switch or save anything.

You can also set the `CLAUDE_CODE_NO_FLICKER` environment variable before starting Claude Code:

```bash theme={null}
CLAUDE_CODE_NO_FLICKER=1 claude
```

For how the [`tui`](/docs/en/settings-reference#tui) setting and the variable combine when both are set, see the setting's entry. After a [failed fullscreen start](#fullscreen-renderer-didnt-finish-starting), Claude Code still honors the variable but not the setting. If you set the variable in your shell, you can still run `/tui default` to switch to the classic renderer.

### Fullscreen by default

Attached [background sessions](/docs/en/agent-view) render fullscreen, and other sessions in [screen reader mode](/docs/en/accessibility) use the classic renderer. Otherwise, Claude Code starts you in the renderer from the first row of this table that matches your setup:

| Your situation | Renderer you start in |
| :- | :- |
| You set [`CLAUDE_CODE_DISABLE_ALTERNATE_SCREEN=1`](/docs/en/env-vars) or `CLAUDE_CODE_NO_FLICKER=0` | Classic |
| You set `CLAUDE_CODE_NO_FLICKER=1` | Fullscreen |
| Claude Code [turned fullscreen off after a failed fullscreen start](#fullscreen-renderer-didnt-finish-starting) on this machine | Classic |
| You're in iTerm2's [`tmux -CC` integration mode](#use-with-tmux), or you're connected over SSH to Claude Code running on Windows | Classic |
| You saved a [`tui` setting](/docs/en/settings-reference#tui) | The renderer the setting names |
| Your session doesn't [fetch feature flags from Anthropic](/docs/en/env-vars#features-that-need-feature-flag-fetching), and Claude Code has stopped offering the startup dialog on this machine | Classic |
| Your session doesn't fetch feature flags from Anthropic, and this machine's first Claude Code launch ran v2.1.239 or later | Fullscreen |
| Your session fetches feature flags from Anthropic, and you first used Claude Code on or after May 6, 2026 | Fullscreen |
| Anything else | Classic |

Sessions that don't fetch feature flags include those through [Amazon Bedrock](/docs/en/amazon-bedrock), [Google Cloud's Agent Platform](/docs/en/google-vertex-ai), or [Microsoft Foundry](/docs/en/microsoft-foundry), and those with telemetry turned off.

If you start in the classic renderer and haven't saved a `tui` setting, Claude Code may open a dialog at startup offering the switch:

* If you accept, Claude Code relaunches the same way `/tui fullscreen` does, carrying the same session state, and saves the setting once the relaunched session has [started successfully](#fullscreen-renderer-didnt-finish-starting).
* If you choose **Not now**, Claude Code doesn't offer again on this machine.
* Claude Code stops offering after it has shown the dialog on three launches, answered or not.

## What changes

Fullscreen rendering changes how the CLI draws to your terminal. The input box stays fixed at the bottom of the screen instead of moving as output streams in. If the input doesn't move while Claude is working, fullscreen rendering is active. Only visible messages are kept in the render tree, so memory stays constant regardless of conversation length.

Because the conversation lives in the alternate screen buffer instead of your terminal's scrollback, a few things work differently:

| Before | Now | Details |
| :- | :- | :- |
| `Cmd+f` or tmux search to find text | `Ctrl+o` for transcript mode, then `/` to search or `[` to write to scrollback | [Search and review the conversation](#search-and-review-the-conversation) |
| Terminal's native click-and-drag to select and copy | In-app selection, copies automatically on mouse release | [Use the mouse](#use-the-mouse) |
| `Cmd`-click to open a URL | `Cmd`-click on macOS, `Ctrl`-click elsewhere | [Use the mouse](#use-the-mouse) |

If mouse capture interferes with your workflow, you can [turn it off](#keep-native-text-selection) while keeping the flicker-free rendering.

## Use the mouse

Fullscreen rendering captures mouse events and handles them inside Claude Code:

* **Click in the prompt input** to position your cursor anywhere in the text you're typing.
* **Click a suggestion in the `/` command or `@` file list** to accept it. Hovering highlights the row under your cursor.
* **Click an option in a select menu** to choose it, such as in `/model` or a permission prompt. If a click doesn't choose the option, click again or use the keyboard.
* **Click an option in a multi-select menu** to toggle it, and click the submit button to confirm your choices. Click a free-text row to type an answer.
* **Click a setting's value in the `/config` panel** to change it, and scroll the settings list with the mouse wheel. Requires Claude Code v2.1.271 or later.
* **Scroll a select or multi-select menu with the mouse wheel** when it has more options than it shows at once, such as the `/model` list in a short terminal window. The wheel scrolls the list while the pointer is over its options. Requires Claude Code v2.1.280 or later.
* **Scroll an overflowing list with its scrollbar.** In list panels such as `/skills`, `/mcp`, and `/plugin`'s Installed list, a scrollbar appears beside a list with more rows than fit while the pointer is over it. Click the track to jump to that point, or drag the thumb. Requires Claude Code v2.1.281 or later.
  * Where the bar has `↑` and `↓` arrows at its ends, click an arrow to scroll a single row, or hold it to keep scrolling. The arrows require Claude Code v2.1.286 or later.
* **Click the `↑ N more` or `↓ N more` row at the edge of a list** to jump to that end of the list without choosing an option. Requires Claude Code v2.1.286 or later.
* **Click a collapsed tool result** to expand it and see the full output. Click again to collapse. The tool call and its result expand together. Only messages that have more to show are clickable.
  * Clicking also expands the output of a `!` shell command, whether an older truncated result or the live progress row while the command runs. Requires Claude Code v2.1.257 or later.
  * Clicking also expands a dim `Message from @<sender>` line when the sender is a [teammate](/docs/en/agent-teams) or another agent running in your session.
* **Hold `Cmd` on macOS, or `Ctrl` on Linux and Windows, and click a URL or file path** to open it. When Claude Code handles the click, file paths in tool output open in your file manager with the file selected.
  * On Linux and WSL, clicking a file path needs a file manager that provides the `org.freedesktop.FileManager1` D-Bus interface. Without one, nothing opens.
  * Claude Code renders a network (UNC) path, such as `\\server\share\file.ts`, as plain text with no link, because opening a network path can send your Windows credentials to the host it names.
  * On macOS, in Ghostty or Warp, hold `Cmd` and click a file path to open it [beside the conversation](#view-a-file-beside-the-conversation) when Claude Code can show it there.
  * In the VS Code integrated terminal and similar xterm.js-based terminals, Claude Code defers to the terminal's own link handler, which uses the same gesture.
* **Click and drag** to select text anywhere in the conversation. Double-click to select a word, file path, or URL. Triple-click to select the line.
  * To select text without dragging, click where the text starts, then hold `Shift` and click where it ends.
  * If `Shift`-clicking doesn't select the text, as in some terminals, double-click a word and extend the selection with `Shift` and the arrow keys. Then press `Ctrl+C` to copy the selection.
* **Scroll with the mouse wheel** to move through the conversation.

Selected text copies to your clipboard automatically on mouse release. To turn this off, toggle Copy on select in `/config`.

With Copy on select off, press `Ctrl+Shift+c` to copy manually. On terminals that support the kitty keyboard protocol, such as kitty, WezTerm, Ghostty, and iTerm2, `Cmd+c` also works. If you have a selection active, `Ctrl+c` copies instead of cancelling.

With a selection active, hold `Shift` and press the arrow keys to extend it from the keyboard. `Shift+↑` and `Shift+↓` scroll the viewport when the selection reaches the top or bottom edge. `Shift+Home` and `Shift+End` extend to the start or end of the current line.

In the normal prompt view, what happens to an active selection depends on the key you press:

* **`Esc`**: Claude Code performs the key's usual action, such as interrupting the running response or dismissing an open dialog, and the selection stays highlighted.
* **`PgUp`, `PgDn`, `Ctrl+Home`, `Ctrl+End`, or `Shift`, `Alt` or `Option`, or `Cmd`, `Win`, or `Super` with an arrow, `Home`, or `End` key**: the selection stays.
* **Any other key, including plain arrow keys, `Enter`, and typed characters**: Claude Code clears the selection.
* **A key bound to [`selection:clear`](/docs/en/keybindings#scroll-actions)**: Claude Code clears the selection, even when the key is `Esc` or another key that otherwise keeps it. The action has no default binding.

In [transcript mode](#search-and-review-the-conversation), the navigation keys listed there also keep the selection.

### View a file beside the conversation

To view a file from your working directory beside the conversation, click an underlined file path in Claude's reply or a file link in a tool call. You need a git repository and a terminal at least 110 columns wide, other than the VS Code integrated terminal. Requires Claude Code v2.1.335 or later.

## Scroll the conversation

Fullscreen rendering handles scrolling inside the app. Use these shortcuts to navigate:

| Shortcut | Action |
| :- | :- |
| `PgUp` / `PgDn` | Scroll up or down by half a screen |
| `Ctrl+Home` | Jump to the start of the conversation |
| `Ctrl+End` | Jump to the latest message and re-enable auto-follow |
| Mouse wheel | Scroll a few lines at a time |

On keyboards without dedicated `PgUp`, `PgDn`, `Home`, or `End` keys, like MacBook keyboards, hold `Fn` with the arrow keys: `Fn+↑` sends `PgUp`, `Fn+↓` sends `PgDn`, `Fn+←` sends `Home`, and `Fn+→` sends `End`. `Ctrl+Fn+→` doesn't reach Claude Code on macOS, so a MacBook keyboard has no working jump-to-bottom chord by default. Instead, use one of these options:

* Click the [jump-to-bottom button](#auto-follow).
* Scroll to the bottom with the mouse wheel to resume following.
* Rebind `scroll:bottom` to a chord your keyboard can send.

These actions are rebindable. See [Scroll actions](/docs/en/keybindings#scroll-actions) for the full list of action names, including half-page and full-page variants that have no default binding.

While you're scrolled up, a dim header row at the top of the conversation shows the most recent prompt that has scrolled above the view. Click the row to jump to that prompt.

### Auto-follow

Scrolling up pauses auto-follow so new output doesn't pull you back to the bottom. A `Jump to bottom` button floats over the bottom edge of the transcript while you're scrolled up, and shows a count such as `3 new messages` when new output arrives. Click it, press `Ctrl+End`, or scroll to the bottom to resume following.

While auto-follow is paused, the view also stays where you scrolled it when a response finishes streaming.

The button's keyboard hint reflects what your keyboard can send. On macOS it suggests clicking, or `Fn+↓` to scroll, because `Ctrl+End` doesn't reach Claude Code from a Mac keyboard. Rebind [`scroll:bottom`](/docs/en/keybindings#scroll-actions) and the button shows your chord on every platform.

On a terminal too narrow for the full label, the button shortens the hint instead of wrapping onto the transcript row underneath.

#### Turn off Auto-scroll

To keep auto-follow paused after you send a message or scroll to the bottom, open `/config` and set [Auto-scroll](/docs/en/settings-reference#autoscrollenabled) to off.

### Mouse wheel scrolling

Mouse wheel scrolling requires your terminal to forward mouse events to Claude Code. Most terminals do this whenever an application requests it. iTerm2 makes it a per-profile setting: if the wheel does nothing but `PgUp` and `PgDn` work, open Settings → Profiles → Terminal and turn on Enable mouse reporting. The same setting is also required for click-to-expand and text selection to work.

If mouse wheel scrolling feels slow, your terminal may be sending one scroll event per physical notch with no multiplier. Some terminals, like Ghostty and iTerm2 with faster scrolling enabled, already amplify wheel events. Others, including the VS Code integrated terminal, send exactly one event per notch. Claude Code can't detect which.

Set `CLAUDE_CODE_SCROLL_SPEED` to multiply the base scroll distance:

```bash theme={null}
export CLAUDE_CODE_SCROLL_SPEED=3
```

A value of `3` matches the default in `vim` and similar applications. The setting accepts any positive value up to 20, including fractional values below 1 such as `0.25` to slow accelerated trackpad and wheel scrolling in terminals that already amplify wheel events.

To adjust scroll speed interactively, run `/scroll-speed`. Scroll while the dialog is open to feel the change immediately. Press `←` and `→` to adjust the speed, `r` to reset to the auto-detected default, and `Enter` to save. The dialog steps in whole numbers up to 10, and on terminals that support finer control it also offers quarter steps down to 0.25.

The command writes the same value the `CLAUDE_CODE_SCROLL_SPEED` environment variable sets, persisted to `~/.claude/settings.json`. The dialog's maximum is 10: if you set a higher value through the environment variable, the dialog shows 10, and saving from the dialog persists 10. The command isn't available in the JetBrains IDE terminal.

Separately from the base speed, Claude Code accelerates the scroll rate when you spin the wheel quickly, so a fast spin covers more distance than the same number of slow notches. To turn acceleration off and keep a constant rate per notch, set `wheelScrollAccelerationEnabled` to `false` in [`settings.json`](/docs/en/settings-reference#all-settings). This setting requires Claude Code v2.1.174 or later.

### Scroll in the JetBrains IDE terminal

In the JetBrains IDE terminal, Claude Code applies its own scroll handling and ignores `CLAUDE_CODE_SCROLL_SPEED`. The terminal sends scroll events at a much higher rate than other emulators, so a multiplier tuned elsewhere overshoots here.

In 2025.2, the terminal also has scroll-wheel bugs that produce spurious arrow keys and wrong-direction events. Claude Code detects these at runtime and mitigates them automatically. For the best scroll experience, upgrade to 2025.3 or later. Claude Code shows a hint the first time you scroll if it detects the bug.

## Search and review the conversation

`Ctrl+o` toggles between the normal prompt and transcript mode.

For a quieter view that shows only your last prompt, a one-line summary of tool calls with edit diffstats, and the final response, run `/focus`. The setting persists across sessions. Run `/focus` again to turn it off.

Transcript mode gains `less`-style navigation and search:

| Key | Action |
| :- | :- |
| `/` | Open search. Type to find matches, `Enter` to accept, `Esc` to cancel and restore your scroll position |
| `n` / `N` | Jump to next or previous match. Works after you've closed the search bar |
| `j` / `k` or `↑` / `↓` | Scroll one line |
| `g` / `G` or `Home` / `End` | Jump to top or bottom |
| `{` / `}` | Jump to the previous or next prompt |
| `Ctrl+u` / `Ctrl+d` | Scroll half a page |
| `Ctrl+b` / `Ctrl+f` or `Space` / `b` | Scroll a full page |
| `Ctrl+o`, `Esc`, or `q` | Exit transcript mode and return to the prompt |

Your terminal's `Cmd+f` and tmux search don't see the conversation because it lives in the alternate screen buffer, not the native scrollback. To hand the content back to your terminal, press `Ctrl+o` to enter transcript mode first, then:

* **`[`**: writes the full conversation into your terminal's native scrollback buffer, with all tool output expanded. The conversation is now ordinary text in your terminal, so `Cmd+f`, tmux copy mode, and any other native tool can search or select it. Long sessions may pause for a moment while this happens. This lasts until you exit transcript mode with `Esc` or `q`, which returns you to fullscreen rendering. The next `Ctrl+o` starts fresh.
* **`v`**: writes the conversation to a temporary file and opens it in `$VISUAL` or `$EDITOR`.

## Watch your changes in the diff panel

In fullscreen rendering, [`/diff`](/docs/en/interactive-mode#review-changes-with-%2Fdiff) opens a panel beside the conversation, so you can watch the changes accumulate while Claude works. [Diff panel](/docs/en/interactive-mode#diff-panel) covers what it shows, when it opens on its own, how to keep it closed, and how to change what it compares against.

## Clear the conversation

Run `/clear` to start a new conversation.

If the display looks garbled or partially blank, press `Ctrl+L` to redraw the screen. The redraw keeps the conversation and your input in place.

`Cmd+K` does the same as `Ctrl+L` when your terminal passes it through to Claude Code. iTerm2 handles `Cmd+K` itself and clears its own screen, and Claude Code detects the cleared screen and repaints the conversation. Before v2.1.280, starting with v2.1.260, pressing `Ctrl+L`, or `Cmd+K` where it reaches Claude Code, cleared the screen in fullscreen rendering. Before v2.1.238, pressing `Ctrl+L` twice within two seconds ran `/clear`.

## Use with tmux

Fullscreen rendering works inside tmux, with three caveats.

To scroll Claude Code with the mouse wheel while another tmux pane is active, turn on tmux's mouse mode in `~/.tmux.conf` and reload your config:

```bash theme={null}
set -g mouse on
```

Fullscreen rendering is incompatible with iTerm2's tmux integration mode, which is the mode you enter with `tmux -CC`. In integration mode, iTerm2 renders each tmux pane as a native split rather than letting tmux draw to the terminal. The alternate screen buffer and mouse tracking don't work correctly there: the mouse wheel does nothing, and double-click can corrupt the terminal state. Don't enable fullscreen rendering in `tmux -CC` sessions. Regular tmux inside iTerm2, without `-CC`, works fine.

tmux releases through the 3.6 series don't implement synchronized output, so under those versions you may see more flicker during redraws than when running Claude Code directly in your terminal. Claude Code probes the terminal for synchronized-output support at startup and uses it when the terminal reports it. If you see flicker under tmux, upgrade to the newest tmux or run Claude Code in its own terminal tab outside tmux.

## Keep native text selection

Mouse capture is the most common friction point, especially over SSH or inside tmux. When Claude Code captures mouse events, your terminal's native copy-on-select stops working. The selection you make with click-and-drag exists inside Claude Code, not in your terminal's selection buffer, so tmux copy mode, Kitty hints, and similar tools don't see it.

Claude Code writes the selection to your system clipboard, and the path it uses depends on your setup. On a local session it runs a native clipboard tool:

* **macOS**: `pbcopy`
* **Linux**: `wl-copy` on Wayland, or `xclip` or `xsel` on X11, whichever is installed. Claude Code writes both the clipboard and the PRIMARY selection, so middle-click paste works.
* **Windows and WSL**: PowerShell `Set-Clipboard`

Inside tmux it also writes to the tmux paste buffer. Over SSH it falls back to OSC 52 escape sequences. Inside GNU screen, Claude Code copies long selections to the clipboard too. Before v2.1.219, if you copied a selection longer than roughly 570 characters, GNU screen printed base64 text into the window instead. Claude Code prints a toast after each copy telling you which path it used.

Some terminals block OSC 52 by default. iTerm2 blocks it until you turn on Settings → General → Selection → Applications in terminal may access clipboard; running [`/terminal-setup`](/docs/en/terminal-config) in iTerm2 enables this for you.

For a one-off native selection, the key to use depends on your terminal:

* **Terminal.app**: `Fn`
* **iTerm2**: `Option`
* **VS Code, Cursor, and Devin Desktop**: `Shift`, or `Option` on macOS with the `terminal.integrated.macOptionClickForcesSelection` setting enabled
* **Most other terminals**: `Shift`

Hold that key while you click and drag. Your terminal handles the selection itself instead of passing it to Claude Code, so copy shortcuts like `Cmd+C` work on what you select. Claude Code also shows the correct key in its on-screen hint.

Over SSH or inside tmux, Claude Code can't always detect the terminal you're connecting from, so the hint lists the candidate keys instead.

If you rely on native selection all the time, set `CLAUDE_CODE_DISABLE_MOUSE=1` to opt out of mouse capture while keeping the flicker-free rendering and flat memory:

```bash theme={null}
CLAUDE_CODE_NO_FLICKER=1 CLAUDE_CODE_DISABLE_MOUSE=1 claude
```

With mouse capture disabled, keyboard scrolling with `PgUp`, `PgDn`, `Ctrl+Home`, and `Ctrl+End` still works, and your terminal handles selection natively. You lose click-to-position-cursor, click-to-expand, URL clicking, and wheel scrolling inside Claude Code.

To keep wheel scrolling but turn off click, drag, and hover handling, set `CLAUDE_CODE_DISABLE_MOUSE_CLICKS=1` instead. `CLAUDE_CODE_DISABLE_MOUSE` takes precedence when both variables are set.

With clicks disabled, Claude Code still captures the mouse, so the wheel and touchpad scroll the conversation but left clicks do nothing inside Claude Code. You still need to hold your terminal's key for native click-and-drag selection. Right-click and middle-click paste continue to work on terminals that support them.

## Troubleshooting

### Stale or misplaced text on screen

Fullscreen rendering sends only the cells that changed between frames. Some terminals, most commonly Windows Terminal and other ConPTY-backed hosts, coalesce these positioned writes incorrectly and leave fragments of earlier output on screen until you resize the window.

Set [`CLAUDE_CODE_ALT_SCREEN_FULL_REPAINT=1`](/docs/en/env-vars) to repaint every cell on every frame instead of sending incremental updates.

On Windows PowerShell:

```powershell theme={null}
$env:CLAUDE_CODE_ALT_SCREEN_FULL_REPAINT = "1"
claude
```

On macOS or Linux:

```bash theme={null}
CLAUDE_CODE_ALT_SCREEN_FULL_REPAINT=1 claude
```

On Windows, Claude Code already enables full repaint automatically for background sessions and [agent view](/docs/en/agent-view), so you only need to set the variable for an interactive fullscreen session you launched directly.

### `Claude Code's fullscreen renderer didn't finish starting last time` appears at startup

If a fullscreen session on this machine crashes before it has started successfully, Claude Code starts your next session in the classic renderer and prints one of two lines. A session has started successfully once it has drawn its first frame and then either stayed up for 10 seconds or you ended it with `/exit`, Ctrl+C, or Ctrl+D. The line you see tells you what Claude Code does after this session:

* After one failed start, you see `Claude Code's fullscreen renderer didn't finish starting last time on this machine`. Claude Code tries fullscreen rendering again in the next session you start
* After two failed starts, you see `Claude Code's fullscreen renderer has repeatedly failed to start on this machine`. Claude Code keeps using the classic renderer until you update Claude Code or run `/tui fullscreen`, and prints nothing in those later sessions

To confirm that a failed start is why you're in the classic renderer, run `/tui` with no argument. While a failed start is the reason, the `Current renderer` line says so.

To keep the classic renderer, run `/tui default`, which saves the `tui` setting without relaunching. To try fullscreen rendering again, run `/tui fullscreen`. If that session doesn't finish starting either, [report the problem](#research-preview).

Before v2.1.236, Claude Code kept starting sessions in fullscreen rendering after a failed start.

#### How Claude Code counts failed starts

* Sessions that count: only sessions that started in fullscreen rendering because your `tui` setting says so, because you accepted the [startup dialog](#fullscreen-by-default), or because Claude Code starts you in fullscreen by default
* `CLAUDE_CODE_NO_FLICKER=1`: if you set it, Claude Code renders that session fullscreen even after a failed start, and doesn't count it
* Count reset: Claude Code counts failed starts per Claude Code version, and a successful fullscreen start resets the count
* Startup dialog: if you accepted the dialog and the relaunched session crashed, Claude Code prints neither line and doesn't show the dialog again on this Claude Code version

## Research preview

Fullscreen rendering is a research preview feature. It has been tested on common terminal emulators, but you may encounter rendering issues on less common terminals or unusual configurations.

If you encounter a problem, run `/feedback` inside Claude Code to report it, or open an issue on the [claude-code GitHub repo](https://github.com/anthropics/claude-code/issues). Include your terminal emulator name and version.

To turn fullscreen rendering off, run `/tui default`, or unset `CLAUDE_CODE_NO_FLICKER` if you enabled it that way. When you switch back with `/tui default`, Claude Code may first show an optional feedback prompt asking what made you switch. Type a reason and press `Enter` to send it, or press `Esc` to skip. The CLI relaunches into the classic renderer either way. To force the classic renderer regardless of the saved `tui` setting, set `CLAUDE_CODE_DISABLE_ALTERNATE_SCREEN=1`. The classic renderer keeps the conversation in your terminal's native scrollback so `Cmd+f` and tmux copy mode work as usual.

Background sessions opened from [agent view](/docs/en/agent-view) or `claude attach` always use fullscreen rendering. The attaching terminal enters the alternate screen buffer to show the session, and the classic renderer has no scrollback or mouse handling there, so the `tui` setting and `CLAUDE_CODE_DISABLE_ALTERNATE_SCREEN` don't apply to them.