# Glossary
Source: https://code.claude.com/docs/en/glossary

Definitions for Claude Code terminology. Learn what agentic loop, compaction, CLAUDE.md, hooks, subagents, MCP, and other core concepts mean.

This glossary defines Claude Code terminology. Each entry links to the page where the concept is covered in depth. For model-level concepts like tokens, temperature, and RAG, see the [platform glossary](https://platform.claude.com/docs/en/about-claude/glossary). For Claude Desktop terms such as desktop extension, MCPB, and DXT, see the [Claude Help Center](https://support.claude.com/).

## A

### Advisor

A second, typically stronger model that Claude consults at key moments in a task, such as before committing to an approach. The advisor is deprecated and turns off starting in January 2027.

Learn more: [Escalate hard decisions with the advisor tool](/docs/en/advisor)

### AGENTS.md

A markdown file of project instructions you write for AI coding agents. If your repository has one and no [CLAUDE.md](#claude-md), Claude reads it as your project instructions. You can change the **Project instructions** setting in `/config` to have Claude read both files or only `CLAUDE.md`. Reading `AGENTS.md` directly requires Claude Code v2.1.277 or later. In some sessions Claude [can't read `AGENTS.md`](/docs/en/memory#when-agents-md-support-is-unavailable), so [import it from a `CLAUDE.md`](/docs/en/memory#share-one-file-with-other-coding-tools) there instead.

Learn more: [AGENTS.md](/docs/en/memory#agents-md)

### Agent teams

Multiple independent Claude Code sessions, called teammates, coordinated by a team lead. Teammates message each other, and you can interact with any of them directly. Agent teams are experimental and disabled by default; see [Enable agent teams](/docs/en/agent-teams#enable-agent-teams).

Learn more: [Run agent teams](/docs/en/agent-teams)

### Agent view

A screen where you start [background sessions](#background-session) and see which ones need your input. Open it with `claude agents`. Agent view is in research preview.

Learn more: [Manage multiple agents with agent view](/docs/en/agent-view)

### Agentic coding

A workflow where the AI can read files, run commands, and make changes autonomously while you watch, redirect, or step away, as opposed to chat-based assistants that only respond with text you must apply yourself. Claude Code is agentic because it has [tools](#tool) that let it act, not just advise.

Learn more: [How Claude Code works](/docs/en/how-claude-code-works)

### Agentic harness

The tools, context management, and execution environment that turn a language model into a capable coding agent. Claude Code is the harness; Claude is the model inside it. The harness supplies file access, shell execution, permission gating, memory loading, and the loop that chains actions together.

Learn more: [How Claude Code works](/docs/en/how-claude-code-works)

### Agentic loop

The cycle Claude works through for every task: gather context, take action, verify results, and repeat until done. Each tool use returns information that informs the next step. You can interrupt the loop at any point to redirect. Most extension points, including [hooks](#hook), [skills](#skill), and [MCP](#mcp-model-context-protocol), plug into specific phases of this loop.

Learn more: [How Claude Code works](/docs/en/how-claude-code-works#the-agentic-loop)

### Artifact

A live, interactive web page Claude Code publishes from your session to a private URL on claude.ai, so you can see output visually or share it instead of reading terminal text. The page updates in place when the session republishes. Artifacts you create from Claude Code appear in the same gallery as artifacts created in claude.ai conversations. Sharing options depend on your plan: see [Share an artifact](/docs/en/artifacts#share-an-artifact).

Learn more: [Share session output as artifacts](/docs/en/artifacts)

### Auto memory

Notes Claude writes for itself based on your corrections and preferences, usually stored per git repository under `~/.claude/projects/` and shared across worktrees. Auto memory is the Claude-written counterpart to [CLAUDE.md](#claude-md), which you write.

Learn more: [Auto memory](/docs/en/memory#auto-memory)

### Auto mode

A [permission mode](#permission-mode) where a classifier model reviews actions instead of you, so Claude Code runs most of them without asking you. Claude Code still asks you before actions your explicit ask rules match. The classifier looks for scope escalation, untrusted infrastructure, and [prompt injection](#prompt-injection), and blocks the actions it judges risky.

* **Claude Code v2.1.283 or later**: auto mode is the [built-in starting permission mode](/docs/en/permission-modes#which-mode-a-session-starts-in) for interactive terminal and VS Code sessions
* **Earlier versions**: auto mode is the built-in starting permission mode only on Pro, Max, Ultra, and Team plans

Learn more: [Eliminate prompts with auto mode](/docs/en/permission-modes#eliminate-prompts-with-auto-mode)

## B

### Background session

A [session](#session) that keeps running without a terminal attached, so you can leave it and come back. Start one with `claude --bg`, or send your current session to the background with `/background`.

Learn more: [Manage multiple agents with agent view](/docs/en/agent-view)

### Bare mode

With `--bare`, Claude Code starts without your hooks, skills, custom commands, subagents, MCP servers, auto memory, or CLAUDE.md, apart from skills in a directory you pass with `--add-dir`. Recommended for CI and scripted calls.

Learn more: [Start faster with bare mode](/docs/en/headless#start-faster-with-bare-mode)

### Bundled skills

Prompt-based playbooks included with Claude Code, such as `/batch`, `/code-review`, `/debug`, and `/loop`. Unlike built-in commands, which execute fixed logic, bundled skills give Claude a detailed prompt and let it orchestrate the work, so they can spawn agents, read files, and adapt to your codebase.

Learn more: [Bundled skills](/docs/en/skills#bundled-skills)

## C

### Channel

An [MCP server](#mcp-model-context-protocol) that pushes events into your running session so Claude can react to things that happen while you're away from the terminal. Channels can be two-way: Claude reads an inbound event and replies back through the same channel. Telegram, Discord, and iMessage are included in the research preview.

Learn more: [Channels](/docs/en/channels)

### Checkpoint

A restore point created at each prompt you send that starts a turn. Claude Code snapshots the files Claude edits so you can restore those files. Press `Esc` twice or run `/rewind` to restore code, conversation, or both to an earlier point, or to summarize part of the conversation from a selected message.

Checkpoints are saved with the conversation, so a resumed session can still `/rewind` to them. Rewinding doesn't undo a Bash command's changes to a file unless Claude had already used its file editing tools on that file in your conversation.

Learn more: [Checkpointing](/docs/en/checkpointing)

### `.claude` directory

The directory where Claude Code reads project-scoped configuration: settings, hooks, skills, subagents, and rules. A project has `.claude/` at its root; your user-level defaults are at `~/.claude/`.

Learn more: [The `.claude` directory](/docs/en/claude-directory)

### CLAUDE.md

A markdown file of persistent instructions you write for Claude, loaded at the start of every session as a user message after the system prompt. Put project conventions, architecture notes, and "always do X" rules here. Project-root CLAUDE.md survives [compaction](#compaction) and is re-read fresh from disk afterward.

You can place CLAUDE.md at project scope in `./CLAUDE.md` or `./.claude/CLAUDE.md`, at user scope in `~/.claude/CLAUDE.md`, or as [managed policy](#managed-settings) for your organization. All discovered files are concatenated into context rather than overriding each other, ordered from broadest scope to most specific. Claude Code can also load a project's [AGENTS.md](#agents-md) files in place of CLAUDE.md.

Learn more: [CLAUDE.md files](/docs/en/memory#claude-md-files)

### Claude Ship

A set of agents that help get your team's GitHub pull requests ready to merge: [Code Review](/docs/en/code-review), [PR Steward](/docs/en/pr-steward), and [Claude Approvals](/docs/en/approvals).

Learn more: [Claude Ship](/docs/en/claude-ship)

### Cloud session

A Claude Code session that keeps running after you close your laptop, because it runs on cloud infrastructure instead of your machine. That infrastructure is Anthropic-managed by default, or a [self-hosted environment](/docs/en/self-hosted-environments) your organization operates. You start one from claude.ai/code, the Claude mobile app, the Desktop app with **Cloud** selected, `claude --cloud`, or a [cloud scheduled task](/docs/en/routines).

A session in your terminal, IDE, or the Desktop app with **Local** selected is a local session; to reach a local session from another device, use [Remote Control](#remote-control).

Learn more: [Use Claude Code in the cloud](/docs/en/claude-code-on-the-web)

### Code Mode

An experimental feature that lets Claude make several [tool](#tool) calls in one step. Claude writes JavaScript that makes the calls, and Claude Code runs it in your session.

Learn more: [Run tool calls from code with Code Mode](/docs/en/code-mode)

### Command

A reusable instruction you invoke by typing `/name` in the prompt. Built-in commands such as `/clear`, `/model`, and `/compact` control the session. You can define your own commands as files in `.claude/commands/`, or install them from a [plugin](#plugin). [Skills](#skill) are the recommended way to package multi-step commands.

Two other uses of the word are unrelated: `claude` CLI subcommands such as `claude mcp add`, listed in the [CLI reference](/docs/en/cli-reference#cli-commands), and the `command` field of a stdio [MCP server](#mcp-server) entry, which specifies the executable Claude Code launches to start the server.

Learn more: [Commands](/docs/en/commands) · [Skills](/docs/en/skills)

### Compaction

Automatic summarization of your conversation when it approaches the [auto-compact window](/docs/en/model-config#context-window-and-auto-compaction). Project-root CLAUDE.md and auto memory survive compaction, but instructions given only in conversation may not. Run `/compact` to trigger manually, optionally with a focus like `/compact focus on the API changes`.

Learn more: [What survives compaction](/docs/en/context-window#what-survives-compaction) · [When context fills up](/docs/en/how-claude-code-works#when-context-fills-up) · [When Claude Code compacts a conversation you leave idle](/docs/en/settings-reference#idlecompaction)

### Connector

An [MCP server](#mcp-server) added to your claude.ai account rather than configured in Claude Code. When you sign in to Claude Code with that account, your connectors appear in `/mcp` alongside the servers you added locally. Organizations can also provision connectors and set per-tool controls on them.

Learn more: [Use MCP servers from claude.ai](/docs/en/mcp#use-mcp-servers-from-claude-ai)

### Context window

The working memory for a session, holding conversation history, file contents, command outputs, CLAUDE.md, auto memory, loaded skills, and system instructions. As you work, context fills up until [compaction](#compaction) summarizes it. Run `/context` to see what's using space. For the underlying model concept, see the [platform glossary](https://platform.claude.com/docs/en/about-claude/glossary#context-window).

Learn more: [Explore the context window](/docs/en/context-window)

## D

### Dispatch

A retired feature that started Claude Code sessions in the Desktop app from tasks you sent from your phone.

Learn more: [Sessions from Dispatch](/docs/en/desktop#sessions-from-dispatch)

### Dynamic workflow

A script that runs many [subagents](#subagent) at once, for work such as a codebase-wide audit or a large migration. Claude writes the script for the task you describe, and it runs in the background while you keep working.

Learn more: [Dynamic workflows](/docs/en/workflows)

## E

### Effort level

A setting that controls adaptive reasoning, which lets the model decide whether and how much to think on each step. Higher effort means more thinking tokens and deeper reasoning; lower effort is faster and cheaper. Effort is supported on Fable models, on Opus 4.6 and later, on Sonnet 4.6 and later, and on Haiku 5.5.

Learn more: [Adjust effort level](/docs/en/model-config#adjust-effort-level)

### Extended thinking

Step-by-step reasoning the model performs before responding. You can adjust it with the [effort level](#effort-level), or cap thinking tokens with `MAX_THINKING_TOKENS` on models with a fixed thinking budget.

Learn more: [Use extended thinking](/docs/en/model-config#extended-thinking)

## F

### Fork

A copy of the conversation so far that takes on separate work. A fork can run as a [subagent](#subagent) that returns its result to your conversation, or as a separate [session](#session).

Learn more: [Fork the current conversation](/docs/en/sub-agents#fork-the-current-conversation) · [Send or copy a session to the background](/docs/en/agent-view#from-inside-a-session)

### Frontmatter

A block of YAML settings at the very top of a Markdown file, between an opening `---` line and a closing `---` line. Skills, subagents, output styles, and rules each read their configuration from frontmatter, such as a skill's `description` or a subagent's `tools`, and treat everything after the closing `---` as the instructions. The opening `---` must be the file's first line. Each file type accepts its own set of fields.

Learn more: [Skill frontmatter](/docs/en/skills#frontmatter-reference), [Subagent frontmatter](/docs/en/sub-agents#supported-frontmatter-fields), [Output style frontmatter](/docs/en/output-styles#frontmatter), [Rule frontmatter](/docs/en/memory#rules-frontmatter-reference)

## H

### Hook

A user-defined handler that executes automatically at a specific point in Claude Code's lifecycle, such as before a tool runs, after a file edit, or at session start. Handlers can be a shell command, HTTP endpoint, MCP tool, LLM prompt, or subagent. Hooks are deterministic: they fire at fixed lifecycle points rather than at the model's discretion.

A hook configuration has three levels:

* **Hook event**: the lifecycle point
* **Matcher**: filters which events fire it
* **Hook handler**: what runs

Learn more: [Get started with hooks](/docs/en/hooks-guide) · [Hooks reference](/docs/en/hooks)

## M

### Managed settings

Settings enforced org-wide by IT or DevOps, delivered from Anthropic's servers through the admin console or deployed to devices at an OS-level path outside `~/.claude`. User and project settings cannot override managed settings. Server-managed delivery applies on [eligible configurations](/docs/en/server-managed-settings#platform-availability); see [Security considerations](/docs/en/server-managed-settings#security-considerations). Use this for security policies, compliance requirements, or standardized tooling across a fleet.

Learn more: [Server-managed settings](/docs/en/server-managed-settings) · [Settings files](/docs/en/settings#where-settings-live)

### MCP (Model Context Protocol)

An open standard for connecting AI tools to external data sources and services. MCP servers give Claude new tools for Slack, Jira, databases, browsers, and hundreds of other integrations. For the protocol itself, see the [platform glossary](https://platform.claude.com/docs/en/about-claude/glossary#mcp-model-context-protocol).

Learn more: [Model Context Protocol](/docs/en/mcp)

### MCP server

A program that gives Claude tools, prompts, or resources over [MCP](#mcp-model-context-protocol). You add servers with `claude mcp add`, in `.mcp.json`, through a [plugin](#plugin), or as a claude.ai [connector](#connector). A local stdio server runs as a process Claude Code starts from the `command` and `args` fields of its configuration, which have nothing to do with the [commands](#command) you type at the prompt.

Learn more: [Model Context Protocol](/docs/en/mcp)

### MCP Tool Search

A context-saving mechanism that defers MCP tool schemas until needed. Only tool names and server instructions load at startup; Claude fetches the full schema on demand when it decides to use a specific tool. This keeps idle MCP servers from consuming much context.

Learn more: [Scale with MCP Tool Search](/docs/en/mcp#scale-with-mcp-tool-search)

### Mod

A [plugin](#plugin) that changes how Claude Code looks and behaves, such as by adding a pane beside the conversation. A mod is made of JavaScript or TypeScript event handlers.

Learn more: [Mods overview](/docs/en/plugins/mods/overview)

## N

### Non-interactive mode

A mode that executes a single prompt and exits without an interactive prompt, invoked with `-p` or `--print`. Used for CI, scripts, and piping. The run is still saved as a resumable session unless you pass `--no-session-persistence`. The [Agent SDK](/docs/en/agent-sdk/overview) is the Python and TypeScript equivalent. Formerly called headless mode.

Learn more: [Run Claude Code programmatically](/docs/en/headless)

## O

### Output style

A configuration that changes the instructions Claude Code gives Claude, to set response behavior, tone, or format. Unlike [CLAUDE.md](#claude-md), which adds project context alongside Claude Code's default instructions, a custom output style adds its own instructions and can leave out the default software engineering instructions.

Learn more: [Output styles](/docs/en/output-styles)

## P

### Permission mode

The baseline approval behavior for the session. Cycle with `Shift+Tab` in the CLI or use the mode selector in VS Code, Desktop, and claude.ai. Available modes are `default`, `acceptEdits`, `plan`, `auto`, `dontAsk`, and `bypassPermissions`.

The `default` mode is labeled Manual in the CLI, in the VS Code and JetBrains extensions, and in the desktop app, and Claude Code accepts `manual` as an alias for the value.

Learn more: [Choose a permission mode](/docs/en/permission-modes)

### Permission rule

A settings entry that allows, asks about, or denies a tool invocation based on the tool name and argument pattern. Rules are evaluated deny→ask→allow, first match wins. Permission rules are fine-grained controls layered on top of the broader [permission mode](#permission-mode).

Learn more: [Configure permissions](/docs/en/permissions)

### Plan mode

A [permission mode](#permission-mode) where Claude researches and proposes changes. It can read, search, and run exploration commands, then presents a plan for approval before starting the work.

Learn more: [Analyze before you edit with plan mode](/docs/en/permission-modes#analyze-before-you-edit-with-plan-mode)

### Plugin

A bundle of skills, hooks, subagents, and MCP servers packaged as a single installable unit. Plugin skills are namespaced as `plugin-name:skill-name` so multiple plugins coexist. Distribute plugins across teams via a [marketplace](#plugin-marketplace).

Learn more: [Plugins](/docs/en/plugins/overview)

### Plugin marketplace

A catalog that lists [plugins](#plugin) and where to fetch each one. You add a marketplace once, then install plugins from it by name.

Learn more: [Get plugins from a marketplace](/docs/en/plugins/overview#get-plugins-from-a-marketplace)

### Projects

A feature where Claude coordinates a stream of related work from one ongoing conversation. Claude runs each task in a separate [session](#session) called a thread. Projects are in public beta.

Learn more: [Let Claude coordinate ongoing work with Projects](/docs/en/claude-projects)

### Prompt injection

Hostile instructions embedded in a file, web page, or tool result that attempt to redirect Claude toward actions you didn't ask for. Claude Code's defenses include the permission system and trust verification. In [auto mode](#auto-mode), a server-side probe scans tool results for suspicious content, and a classifier reviews actions.

Learn more: [Protect against prompt injection](/docs/en/security#protect-against-prompt-injection)

## R

### Remote Control

A way to continue a local Claude Code session from your phone or browser via claude.ai. Your code execution and files stay on your machine; the interface is remote. Different from a [cloud session](/docs/en/claude-code-on-the-web), which runs in a cloud sandbox.

Learn more: [Remote Control](/docs/en/remote-control)

### Rules

Modular instruction files in `.claude/rules/` that load alongside CLAUDE.md. A rule can be path-scoped with YAML `paths:` frontmatter so it only loads [on demand](/docs/en/memory#path-specific-rules) for matching files, keeping context lean.

Learn more: [Organize rules with `.claude/rules/`](/docs/en/memory#organize-rules-with-claude/rules/)

## S

### Sandboxing

OS-level filesystem and network isolation for the Bash tool. Sandboxing is a separate layer from [permission rules](#permission-rule).

Learn more: [Sandboxing](/docs/en/sandboxing)

### Scheduled task

A prompt that runs automatically, such as on a recurring interval or once at a set time. Scheduled tasks differ in where they run:

* **[Cloud scheduled task](/docs/en/routines)**: runs as a [cloud session](#cloud-session)
* **[Desktop scheduled task](/docs/en/desktop-scheduled-tasks)**: runs on your machine through the Desktop app
* **[Session-scoped scheduled task](/docs/en/scheduled-tasks)**: runs inside an open session, for example with `/loop`

Learn more: [Compare scheduling options](/docs/en/scheduled-tasks#compare-scheduling-options)

### Session

A conversation tied to your current directory, with its own independent [context window](#context-window). Sessions can be resumed with `claude -c`, forked with `--fork-session` to preserve history under a new session ID, or run in parallel across terminals. Running `/clear` starts a new session; the previous one stays stored and is available via `/resume`. Each session's transcript is stored under `~/.claude/projects/`.

Learn more: [Work with sessions](/docs/en/how-claude-code-works#work-with-sessions)

### Settings layers

The hierarchy Claude Code reads configuration from. From highest to lowest precedence, the layers are [managed policy](#managed-settings), settings you pass with the `--settings` flag, local settings at `.claude/settings.local.json`, project settings at `.claude/settings.json`, and user settings at `~/.claude/settings.json`. Most lists, such as `permissions.allow`, [merge across files](/docs/en/settings#lists-merge-instead-of-overriding). See [Settings precedence](/docs/en/settings#settings-precedence).

Learn more: [Settings files](/docs/en/settings#where-settings-live)

### Skill

A `SKILL.md` file containing instructions, knowledge, or a workflow that Claude adds to its toolkit. Claude loads a skill automatically when relevant, or you invoke it directly with `/skill-name`. Skills follow the Agent Skills open standard; Claude Code extends it with invocation control and subagent execution.

Skills are the recommended successor to custom commands. A file at `.claude/commands/deploy.md` and one at `.claude/skills/deploy/SKILL.md` both create `/deploy` and work the same way; existing command files continue to work.

Learn more: [Extend Claude with skills](/docs/en/skills)

### Subagent

A specialized AI assistant that runs in its own context window with a custom system prompt, specific tool access, and your permission rules. It works on a delegated task and returns a summary to the main conversation. Use subagents to keep large explorations out of your primary context or run parallel research. A subagent stays inside the session that spawned it. To pass findings between separate sessions, use [cross-session messaging](/docs/en/cross-session-messaging).

Built-in subagents include Explore, Plan, and general-purpose.

Learn more: [Create custom subagents](/docs/en/sub-agents)

### Surface

Any place you access Claude Code: the CLI, VS Code, JetBrains, Desktop, or claude.ai. All surfaces share the same engine. Sessions on your machine read your local CLAUDE.md, settings, and skills; [cloud sessions](/docs/en/cloud-environments#what-carries-over-from-your-setup) start from a fresh clone of your repository and don't read `~/.claude/` on your machine. Slack and the Chrome extension are integrations that connect to a surface rather than surfaces themselves.

Learn more: [Platforms and integrations](/docs/en/platforms)

### System prompt

The instructions Claude reads ahead of your conversation on every request, covering how Claude uses tools, behaves safely, and formats its responses. You can add to the system prompt with `--append-system-prompt` or replace it with `--system-prompt`. The system prompt is the first layer of the [prompt cache](/docs/en/prompt-caching#how-the-cache-is-organized).

Your [CLAUDE.md](#claude-md) files and the instructions of your [output style](#output-style) aren't part of the system prompt. Claude Code delivers them in the conversation as [system reminders](#system-reminder).

Learn more: [System prompt flags](/docs/en/cli-reference#system-prompt-flags)

### System reminder

A message that Claude Code, as the [harness](#agentic-harness), adds to the conversation to give Claude context. You don't send system reminders yourself. Claude Code inserts them as a session runs, for example when the session starts or when a hook returns text. Claude reads them alongside your messages. The following all reach Claude as system reminders:

* Your [CLAUDE.md](#claude-md) files
* The instructions of your [output style](#output-style)
* Text a [hook](#hook) returns as `additionalContext`
* The list of available [skills](#skill)
* A note that a file Claude edited earlier has since changed on disk
* The commit and pull request attribution lines

In a logged API request, a system reminder appears wrapped in `<system-reminder>` tags inside a user message, or on some models as a separate message with the `system` role.

Learn more: [Context Claude Code adds outside the system prompt](/docs/en/agent-sdk/modifying-system-prompts#context-claude-code-adds-outside-the-system-prompt)

## T

### Teleport

A command, `/teleport`, that pulls a cloud Claude Code session into your local terminal. The reverse direction is `--cloud`, which sends a local task to run in the cloud.

Learn more: [Continue a cloud session in your terminal](/docs/en/claude-code-on-the-web#from-cloud-to-terminal)

### Tool

An action Claude can take: read a file, edit code, run a shell command, search the web, spawn a subagent. Tools are what make Claude Code agentic. Without them, Claude can only respond with text. Each tool use returns a result that informs Claude's next decision in the [agentic loop](#agentic-loop).

Learn more: [Tools available to Claude](/docs/en/tools-reference)

### Transcript

The stored record of a [session](#session). The conversation is what you and Claude exchange; the transcript is that conversation kept as a file, by default at `~/.claude/projects/<project>/<session-id>.jsonl`. Claude Code reads the file back when you resume, which is how a conversation continues after the session ends. For the on-screen view of the same conversation, see the [transcript viewer](/docs/en/interactive-mode#transcript-viewer).

Learn more: [Where transcripts are stored](/docs/en/sessions#where-transcripts-are-stored)

### Turn

One complete response from Claude within a [session](#session). A turn begins when you send a message and ends when Claude finishes responding, with any number of [tool](#tool) calls in between. [Stop hooks](#hook) fire at the end of each turn. A session consists of many turns, and the [agentic loop](#agentic-loop) describes what happens inside one.

Learn more: [How Claude Code works](/docs/en/how-claude-code-works#the-agentic-loop)

## U

### Ultracode

A setting that has Claude plan a [dynamic workflow](#dynamic-workflow) for each substantive task in the session. Turn it on with `/effort ultracode`. Requests use more tokens while it's on.

Learn more: [Let Claude decide with ultracode](/docs/en/workflows#let-claude-decide-with-ultracode) · [Ask for a workflow in your prompt](/docs/en/workflows#ask-for-a-workflow-in-your-prompt)

## V

### Verification loop

How a session knows the work is actually done instead of accepting a result that looks plausible. You give Claude a check it can run, such as a test suite, a build, or a screenshot comparison, and Claude iterates until the check passes instead of stopping after one attempt. A verification loop is the prerequisite for [`/goal`](/docs/en/goal), unattended runs, and [dynamic workflows](/docs/en/workflows): without one, the only thing deciding the agent is finished is the agent itself.

Learn more: [Give Claude a check to run](/docs/en/best-practices#give-claude-a-check-to-run)

## W

### Workspace trust

The approval you give a directory in the [workspace trust dialog](/docs/en/security#additional-safeguards). Until you trust a directory, Claude Code holds back some of the content its repository supplies, such as project allow rules and marketplaces from `.claude/settings.json`. To see what Claude Code holds back, and what a `-p` session runs without the dialog, read [What runs before you trust a folder](/docs/en/permissions#what-runs-before-you-trust-a-folder).

Learn more: [Project allow rules and workspace trust](/docs/en/permissions#project-allow-rules-and-workspace-trust)

### Worktree isolation

An isolation mode that runs Claude in a separate git worktree under `.claude/worktrees/`, enabled with the `-w` flag or `isolation: worktree` in subagent config. Changes stay on a separate branch in a separate directory, so parallel agents each edit their own copy of the files.

Learn more: [Run parallel sessions with git worktrees](/docs/en/worktrees)

***

## Deprecated and renamed terms

These terms appear in older docs, blog posts, and community content. Use the current name when searching this site.

| Old term | Now called | Notes |
| - | - | - |
| Headless mode | [Non-interactive mode](#non-interactive-mode) | Same `-p` flag, same behavior |
| Web session; "Claude Code on the web" as the name for any cloud session | [Cloud session](#cloud-session) | "Claude Code on the web" now names only the browser surface at claude.ai/code |
| Custom commands | [Skills](#skill) | `.claude/commands/` files still work |
| Slash commands | Commands | "Slash" dropped from product copy |
| Routines | [Cloud scheduled tasks](/docs/en/routines) | `/routines` is an alias for `/schedule` |
| Extra usage | [Usage credits](/docs/en/costs#add-usage-credits-to-your-subscription) | The command is `/usage-credits` |
| `Task` tool that started subagents | [Agent tool](/docs/en/tools-reference#agent-tool-behavior) | `Task(...)` in settings and agent definitions still works |