# Hooks reference
Source: https://code.claude.com/docs/en/hooks

Reference for Claude Code hook events, configuration schema, JSON input/output formats, exit codes, async hooks, HTTP hooks, prompt hooks, and MCP tool hooks.

> [!TIP]
>
> For a quickstart guide with examples, see [Automate actions with hooks](/docs/en/hooks-guide).

Hooks are user-defined shell commands, HTTP endpoints, MCP tool calls, LLM prompts, or subagents that execute automatically at specific points in Claude Code's lifecycle. Hooks run in the terminal, IDE extensions, the [Desktop app](/docs/en/desktop-quickstart), and [cloud sessions](/docs/en/claude-code-on-the-web). Use this reference to look up event schemas, configuration options, JSON input/output formats, and advanced features like async hooks, HTTP hooks, and MCP tool hooks.

A plugin can also register hooks as JavaScript functions that Claude Code calls in its own process, which can draw in the interface as well as act on events. A plugin that does is a [mod](/docs/en/plugins/mods/overview), and those function hooks are covered in [React to events](/docs/en/plugins/mods/events) rather than here. The hooks on this page keep working alongside mods.

## Hook lifecycle

Claude Code runs hooks at specific points during a session. When an event fires and a matcher matches, Claude Code passes JSON context about the event to your hook handler. For command hooks, input arrives on stdin. For HTTP hooks, it arrives as the POST request body. Your handler can then inspect the input, take action, and optionally return a decision.

Events fall into three cadences:

* per session: `SessionStart` and `SessionEnd`
* per turn: `UserPromptSubmit`, `Stop`, `StopFailure`, and `Interrupt`
* on every tool call inside the agentic loop: `PreToolUse` and `PostToolUse`, except [`EndConversation`](/docs/en/tools-reference#endconversation-tool-behavior) calls, which skip both

![Hook lifecycle diagram showing optional Setup feeding into SessionStart, then a per-turn loop containing UserPromptSubmit, UserPromptExpansion for slash commands, the nested agentic loop (PreToolUse, PermissionRequest, PostToolUse, PostToolUseFailure, PostToolBatch, SubagentStart/Stop, TaskCreated, TaskCompleted), and Stop, StopFailure, or Interrupt, followed by TeammateIdle, PreCompact, PostCompact, and SessionEnd, with Elicitation and ElicitationResult nested inside MCP tool execution, PermissionDenied as a side branch from PermissionRequest for auto-mode denials, WorktreeCreate, WorktreeRemove, Notification, ConfigChange, InstructionsLoaded, CwdChanged, FileChanged, and DirectoryAdded as standalone async events, PreSkillShellCommand as a standalone blocking event that runs before a shell command in a loading skill, PreModelSwitch as a standalone sequential event that runs before a requested model switch, PostModelSwitch as a standalone async event that runs after the session's model changes, and MessageDisplay as a display-only event that runs while assistant message text streams](https://mintcdn.com/claude-code/gL7ZNMqlDOLl_1GR/images/hooks-lifecycle.svg?fit=max\&auto=format\&n=gL7ZNMqlDOLl_1GR\&q=85\&s=49fa0aeae84cbf0bd046dae3bc4d137b)

The table below summarizes when each event fires. The [Hook events](#hook-events) section documents the full input schema and decision control options for each one.

| Event | When it fires |
| :- | :- |
| `SessionStart` | When a session begins or resumes |
| `Setup` | When you start Claude Code with `--init-only`, or with `--init` or `--maintenance` in `-p` mode. For one-time preparation in CI or scripts |
| `UserPromptSubmit` | When a prompt is submitted, before Claude processes it. Also fires on [turns Claude Code starts on its own](/docs/en/hooks#userpromptsubmit) |
| `UserPromptExpansion` | When a user-typed command expands into a prompt, before it reaches Claude. Can block the expansion |
| `PreSkillShellCommand` | Before a skill's [injected shell command](/docs/en/skills#inject-dynamic-context) runs. Can block the command |
| `PreToolUse` | Before a tool call executes. Can block it |
| `PermissionRequest` | When a tool call needs a permission decision |
| `PermissionDenied` | When auto mode denies a tool call, including denials without a classifier verdict. Use JSON `hookSpecificOutput.retry: true` to tell the model it may retry the denied tool call. Claude Code ignores `retry` when the classifier produced no verdict |
| `PostToolUse` | After a tool call succeeds |
| `PostToolUseFailure` | After a tool call fails |
| `PostToolBatch` | After a full batch of parallel tool calls resolves, before the next model call |
| `Notification` | When Claude Code sends a notification |
| `MessageDisplay` | While assistant message text is displayed |
| `SubagentStart` | When a subagent is spawned |
| `SubagentStop` | When a subagent finishes |
| `TaskCreated` | When a task is being created via `TaskCreate` |
| `TaskCompleted` | When a task is being marked as completed |
| `Stop` | When Claude finishes responding |
| `StopFailure` | When the turn ends due to an API error |
| `Interrupt` | When an interrupt ends the main conversation's turn |
| `TeammateIdle` | When an [agent team](/docs/en/agent-teams) teammate is about to go idle |
| `InstructionsLoaded` | When a CLAUDE.md or `.claude/rules/*.md` file is loaded into context. Fires at session start and when files are lazily loaded during a session |
| `ConfigChange` | When a configuration file changes during a session |
| `CwdChanged` | When the working directory changes, for example when Claude executes a `cd` command. Useful for reactive environment management with tools like direnv |
| `DirectoryAdded` | When a working directory is added mid-session via `/add-dir` or the SDK `register_repo_root` control request |
| `FileChanged` | When a watched file changes on disk. The `matcher` field specifies which filenames to watch |
| `WorktreeCreate` | When a worktree is being created via `--worktree`, `isolation: "worktree"`, or for a background session. Replaces default git behavior |
| `WorktreeRemove` | When a worktree that a `WorktreeCreate` hook created is being removed |
| `PreCompact` | Before context compaction |
| `PostCompact` | After context compaction completes |
| `PreModelSwitch` | Before Claude Code applies a model switch that you or a client requested. Can block the switch |
| `PostModelSwitch` | After the session's model changes, including changes Claude Code makes on its own, such as restoring the model when you resume a session |
| `Elicitation` | When an MCP server requests user input during a tool call |
| `ElicitationResult` | After a user responds to an MCP elicitation, before the response is sent back to the server |
| `SessionEnd` | When a session terminates |

### How a hook resolves

To see how the event, the matcher, and the handler fit together, consider this `PreToolUse` hook that blocks `rm -rf` commands.

> [tab] macOS/Linux
>
> The matcher narrows to Bash tool calls and [Monitor commands](#match-monitor-commands), and the `if` condition narrows further to Bash subcommands matching `rm *`:
>
> ```json theme={null}
> {
>   "hooks": {
>     "PreToolUse": [
>       {
>         "matcher": "Bash",
>         "hooks": [
>           {
>             "type": "command",
>             "if": "Bash(rm *)",
>             "command": "${CLAUDE_PROJECT_DIR}/.claude/hooks/block-rm.sh",
>             "args": []
>           }
>         ]
>       }
>     ]
>   }
> }
> ```
>
> This script denies the call if the command contains `rm -rf`.
>
> Save it to `.claude/hooks/block-rm.sh` in your project:
>
> ```bash theme={null}
> #!/bin/bash
> # .claude/hooks/block-rm.sh
>
> # Deny the tool call if jq can't read the input.
> # A missing command becomes an empty string, so the script makes no decision.
> COMMAND=$(jq -er '.tool_input.command // ""') || {
>   echo '{"hookSpecificOutput": {"hookEventName": "PreToolUse", "permissionDecision": "deny", "permissionDecisionReason": "Hook could not read its input"}}'
>   exit 0
> }
>
> if echo "$COMMAND" | grep -q 'rm -rf'; then
>   jq -n '{
>     hookSpecificOutput: {
>       hookEventName: "PreToolUse",
>       permissionDecision: "deny",
>       permissionDecisionReason: "Destructive command blocked by hook"
>     }
>   }'
> else
>   exit 0  # no decision; normal permission flow applies
> fi
> ```
>
> From a shell in your project directory, make the script executable so Claude Code can run it:
>
> ```bash theme={null}
> chmod +x .claude/hooks/block-rm.sh
> ```
>
> This script and the other Bash examples on this page that parse JSON input use `jq`, so install it and make sure it's on your `PATH` before trying them.

> [tab] Windows (PowerShell)
>
> The matcher `Bash|PowerShell` covers the [PowerShell tool](#powershell) as well as Bash. A single `if` rule names one tool, so each tool gets its own handler:
>
> * **Bash**: narrows to subcommands matching `rm *`
> * **PowerShell**: narrows to commands matching `Remove-Item *`
>
> Both handlers run the same script through `powershell.exe`:
>
> ```json theme={null}
> {
>   "hooks": {
>     "PreToolUse": [
>       {
>         "matcher": "Bash|PowerShell",
>         "hooks": [
>           {
>             "type": "command",
>             "if": "Bash(rm *)",
>             "command": "powershell.exe",
>             "args": [
>               "-NoProfile",
>               "-ExecutionPolicy",
>               "Bypass",
>               "-File",
>               "${CLAUDE_PROJECT_DIR}/.claude/hooks/block-rm.ps1"
>             ]
>           },
>           {
>             "type": "command",
>             "if": "PowerShell(Remove-Item *)",
>             "command": "powershell.exe",
>             "args": [
>               "-NoProfile",
>               "-ExecutionPolicy",
>               "Bypass",
>               "-File",
>               "${CLAUDE_PROJECT_DIR}/.claude/hooks/block-rm.ps1"
>             ]
>           }
>         ]
>       }
>     ]
>   }
> }
> ```
>
> The `-ExecutionPolicy Bypass` flag lets PowerShell run the local script file unless [Group Policy blocks it](/docs/en/tools-reference#enable-the-powershell-tool). To deny the call when the script can't run, [set `onFailure` to `"block"`](#block-the-action-when-a-hook-fails) on both handlers. The `-NoProfile` flag skips loading your PowerShell profile so the hook starts fast.
>
> The script denies the call if the command contains either of these patterns:
>
> * `rm -rf`
> * `Remove-Item` followed by `-Recurse`
>
> Save this script to `.claude/hooks/block-rm.ps1` in your project:
>
> ```powershell theme={null}
> # .claude/hooks/block-rm.ps1
>
> # Deny the tool call if PowerShell can't read the input.
> $callInput = $null
> try { $callInput = [Console]::In.ReadToEnd() | ConvertFrom-Json -ErrorAction Stop } catch {}
> if ($null -eq $callInput) {
>   '{"hookSpecificOutput": {"hookEventName": "PreToolUse", "permissionDecision": "deny", "permissionDecisionReason": "Hook could not read its input"}}'
>   exit 0
> }
>
> $command = $callInput.tool_input.command
>
> if ($command -match 'rm -rf|Remove-Item.*-Recurse') {
>   @{
>     hookSpecificOutput = @{
>       hookEventName = "PreToolUse"
>       permissionDecision = "deny"
>       permissionDecisionReason = "Destructive command blocked by hook"
>     }
>   } | ConvertTo-Json
> } else {
>   exit 0  # no decision; normal permission flow applies
> }
> ```

Now suppose Claude Code decides to run `Bash "rm -rf /tmp/build"` against the macOS/Linux config. Here's what happens:

![Diagram of hook resolution: PreToolUse fires, the matcher checks for a Bash match, then the if condition checks for a Bash(rm \*) match. If both match, the hook command runs and returns permissionDecision deny, so the tool call is blocked and Claude Code continues. If either check fails to match, the hook is skipped and the tool call is allowed to proceed.](https://mintcdn.com/claude-code/gL7ZNMqlDOLl_1GR/images/hook-resolution.svg?fit=max\&auto=format\&n=gL7ZNMqlDOLl_1GR\&q=85\&s=85c808178046e5d884af86cb48184932)

**1. Event fires**

The `PreToolUse` event fires. Claude Code sends the tool input as JSON on stdin to the hook:

```json theme={null}
{ "tool_name": "Bash", "tool_input": { "command": "rm -rf /tmp/build" }, ... }
```

**2. Matcher checks**

The matcher `"Bash"` matches the tool name, so this hook group activates. If you omit the matcher or use `"*"`, the group activates on every occurrence of the event.

**3. If condition checks**

The `if` condition `"Bash(rm *)"` matches because `rm -rf /tmp/build` is a subcommand matching `rm *`, so this handler spawns. If the command had been `npm test`, the `if` check would fail and `block-rm.sh` would never run, avoiding the process spawn overhead. The `if` field is optional; without it, every handler in the matched group runs.

**4. Hook handler runs**

The script inspects the full command and finds `rm -rf`, so it prints a decision to stdout:

```json theme={null}
{
  "hookSpecificOutput": {
    "hookEventName": "PreToolUse",
    "permissionDecision": "deny",
    "permissionDecisionReason": "Destructive command blocked by hook"
  }
}
```

If the command had been a safer `rm` variant like `rm file.txt`, the script would hit `exit 0` instead. Exit code 0 with no output means the hook has no decision to report, so the tool call continues through the normal [permission flow](/docs/en/permissions). The hook can deny the call, but staying silent doesn't approve it.

**5. Claude Code acts on the result**

Claude Code reads the JSON decision, blocks the tool call, and shows Claude the reason.

The [Configuration](#configuration) section below documents the full schema, and each [hook event](#hook-events) section documents what input your command receives and what output it can return.

## Configuration

Hooks are defined in JSON settings files. The configuration has three levels of nesting:

1. Choose a [hook event](#hook-events) to respond to, like `PreToolUse` or `Stop`
2. Add a [matcher group](#matcher-patterns) to filter when it fires, like "for the Bash tool"
3. Define one or more [hook handlers](#hook-handler-fields) to run when matched

See [How a hook resolves](#how-a-hook-resolves) above for a complete walkthrough with an annotated example.

> [!NOTE]
>
> This page uses specific terms for each level: **hook event** for the lifecycle point, **matcher group** for the filter, and **hook handler** for the shell command, HTTP endpoint, MCP tool, prompt, or agent that runs. "Hook" on its own refers to the general feature.

### Hook locations

Where you define a hook determines its scope:

| Location | Scope | Shareable |
| :- | :- | :- |
| `~/.claude/settings.json` | All your projects | No, local to your machine |
| `.claude/settings.json` | Single project | Yes, can be committed to the repo |
| `.claude/settings.local.json` | Single project | No, gitignored when Claude Code saves a setting to it |
| Managed policy settings | Organization-wide | Yes, admin-controlled |
| [Plugin](/docs/en/plugins/overview) `hooks/hooks.json` | When plugin is enabled | Yes, bundled with the plugin |
| [Skill](/docs/en/skills) frontmatter | See [Hooks in skills and agents](#hooks-in-skills-and-agents) | Yes, defined in the skill file |
| [Subagent](/docs/en/sub-agents) frontmatter | While that subagent is running | Yes, defined in the subagent file |

Hook entries merge across settings levels. User, project, and local settings add their own hooks without removing managed ones.

Hooks also run in subagents and cloud sessions:

* **[Subagents](/docs/en/sub-agents)**: hooks from settings files, managed policy settings, and plugins run on a subagent's tool events, such as `PreToolUse` and `PostToolUse`. To identify the subagent, read the `agent_id` and `agent_type` [common input fields](#common-input-fields).
* **[Cloud sessions](/docs/en/claude-code-on-the-web)**: these sessions don't read your local `~/.claude/settings.json`. To check which hooks reach a cloud session, see [what carries over from your setup](/docs/en/cloud-environments#what-carries-over-from-your-setup). For a self-hosted environment, see [how each session's config is assembled](/docs/en/self-hosted-environments-configuration#how-each-session’s-config-is-assembled).

#### Restrict which hooks run

To block user, project, and local hooks, administrators can turn on [`allowManagedHooksOnly`](/docs/en/settings-reference#allowmanagedhooksonly) in [managed settings](/docs/en/managed-settings). For how the setting treats plugin hooks and what else it restricts, see [what runs under `allowManagedHooksOnly`](/docs/en/settings-reference#what-runs-under-allowmanagedhooksonly).

#### Limit HTTP hooks

Set these [HTTP hook allowlists](/docs/en/settings-reference#hook-and-skill-settings) in managed settings to cover hooks your organization deploys, or in any settings file to cover other hooks:

* `allowedHttpHookUrls`: when defined, Claude Code runs an HTTP hook handler only if its URL matches the merged allowlist
* `httpHookAllowedEnvVars`: when defined, Claude Code interpolates only the environment variables on that list into hook headers

### Matcher patterns

The `matcher` field filters when hooks fire. How a matcher is evaluated depends on the characters it contains:

| Matcher value | Evaluated as |
| :- | :- |
| `"*"`, `""`, or omitted | Match all, so the hook fires on every occurrence of the event |
| Only letters, digits, `_`, `-`, spaces, `,`, and `\|` | Exact string, or list of exact strings separated by `\|` or `,` with optional surrounding whitespace |
| Contains any other character | JavaScript regular expression, unanchored |

These example matchers use exact strings:

* `Bash` matches the Bash tool, and on PreToolUse and PermissionRequest also [Monitor commands](#match-monitor-commands)
* `Edit|Write` and `Edit, Write` each match either tool exactly
* `code-reviewer` matches only that agent type

These example matchers are regular expressions:

* `^Notebook` matches any tool whose name starts with `Notebook`
* `mcp__memory__.*` matches every tool from the `memory` server

A matcher on the regular-expression path is tested with JavaScript's `RegExp.prototype.test`, which succeeds on a match anywhere in the value. `Edit.*` matches both `Edit` and `NotebookEdit`; wrap the pattern in `^` and `$`, as in `^Edit$`, when you need a whole-string match.

`FileChanged` and `StopFailure` use a narrower exact-match set of letters, digits, `_`, and `|` only. A hyphen, space, or comma in a matcher for those two events keeps it on the regular-expression path, and only `|` separates alternatives. Every other event with matcher support in the table that follows accepts `|` or `,`.

The `FileChanged` event doesn't follow these rules when building its watch list. See [FileChanged](#filechanged).

Each event type matches on a different field:

| Event | What the matcher filters | Example matcher values |
| :- | :- | :- |
| `PreToolUse`, `PostToolUse`, `PostToolUseFailure`, `PermissionRequest`, `PermissionDenied` | tool name | `Bash`, `Edit\|Write`, `mcp__.*` |
| `SessionStart` | how the session started | `startup`, `resume`, `clear`, `compact`, `fork` |
| `Setup` | which CLI flag triggered setup | `init`, `maintenance` |
| `SessionEnd` | why the session ended | `clear`, `resume`, `logout`, `prompt_input_exit`, `other` |
| `Notification` | notification type | `permission_prompt`, `idle_prompt`, `auth_success`, `auth_storage_failure`, `elicitation_dialog`, `elicitation_url_dialog`, `elicitation_complete`, `elicitation_response`, `agent_needs_input`, `agent_completed`, `quota_auto_resume_fired`, `quota_auto_resume_stale`, `quota_auto_resume_disabled`, `plugin_notification` |
| `SubagentStart` | agent type | `general-purpose`, `Explore`, `Plan`, custom agent names, or plugin-scoped names like `^my-plugin:reviewer$` |
| `PreCompact`, `PostCompact` | what triggered compaction | `manual`, `auto` |
| `PreModelSwitch`, `PostModelSwitch` | canonical name of the model the session switches to, as described under [PreModelSwitch](#premodelswitch) | `claude-opus-5`, `claude-opus-4-6\|claude-opus-5`, `.*opus.*` |
| `SubagentStop` | agent type | same values as `SubagentStart` |
| `ConfigChange` | configuration source | `user_settings`, `project_settings`, `local_settings`, `policy_settings`, `skills` |
| `CwdChanged` | no matcher support | always fires on every occurrence |
| `DirectoryAdded` | how the directory was added | `slash_command`, `register_repo_root` |
| `FileChanged` | literal filenames to watch (see [FileChanged](#filechanged)) | `.envrc\|.env` |
| `StopFailure` | error type | `rate_limit`, `authentication_failed`, `oauth_org_not_allowed`, `account_on_hold`, `billing_error`, `invalid_request`, `model_not_found`, `server_error`, `max_output_tokens`, `cloud_credential_error`, `unknown` |
| `Interrupt` | interrupt source | `user`, `session`, `system` |
| `InstructionsLoaded` | load reason | `session_start`, `nested_traversal`, `path_glob_match`, `include`, `compact` |
| `UserPromptExpansion` | command name | your skill or command names |
| `PreSkillShellCommand` | tool that runs the command | `Bash`, `PowerShell` |
| `Elicitation` | MCP server name | your configured MCP server names |
| `ElicitationResult` | MCP server name | same values as `Elicitation` |
| `UserPromptSubmit`, `PostToolBatch`, `Stop`, `TeammateIdle`, `TaskCreated`, `TaskCompleted`, `WorktreeCreate`, `WorktreeRemove`, `MessageDisplay` | no matcher support | always fires on every occurrence |

To run a `StopFailure` hook when cloud credentials fail to load, match the error type `cloud_credential_error`. That error type requires Claude Code v2.1.267 or later, or v2.1.317 or later for Azure credentials.

For most events, Claude Code evaluates the matcher against a field from the [JSON input](#hook-input-and-output) it sends to your hook on stdin. On tool events, that field is `tool_name`. For `PreModelSwitch` and `PostModelSwitch`, Claude Code evaluates the matcher against the canonical name it derives from the `to_model` field, as described under [PreModelSwitch](#premodelswitch). Each [hook event](#hook-events) section lists the matcher values and the input schema for that event.

This example runs a linting script only when Claude writes or edits a file:

```json theme={null}
{
  "hooks": {
    "PostToolUse": [
      {
        "matcher": "Edit|Write",
        "hooks": [
          {
            "type": "command",
            "command": "/path/to/lint-check.sh"
          }
        ]
      }
    ]
  }
}
```

If you add a `matcher` field to an event without matcher support, it is silently ignored.

For tool events, you can filter more narrowly by setting the [`if` field](#common-fields) on individual hook handlers. `if` uses [permission rule syntax](/docs/en/permissions) to match against the tool name and arguments together, so `"Bash(git *)"` runs when any subcommand of the Bash input matches `git *` and `"Edit(*.ts)"` runs only for TypeScript files.

#### Match MCP tools

[MCP](/docs/en/mcp) server tools appear as regular tools in tool events such as `PreToolUse`, so you can match them the same way you match any other tool name.

MCP tools follow the naming pattern `mcp__<server>__<tool>`, for example:

* `mcp__memory__create_entities`: Memory server's create entities tool
* `mcp__filesystem__read_file`: Filesystem server's read file tool
* `mcp__github__search_repositories`: GitHub server's search tool

To match every tool from a server, append `.*` to the server prefix. The `.*` is required: a matcher like `mcp__memory` or `mcp__brave-search` contains only exact-match characters, so it is compared as an exact string and matches no tool.

* `mcp__memory__.*` matches all tools from the `memory` server
* `mcp__brave-search__.*` matches all tools from a server whose name contains a hyphen
* `mcp__.*__write.*` matches any tool whose name starts with `write` from any server

Tools from a [plugin-bundled MCP server](/docs/en/mcp#plugin-provided-mcp-servers) use a scoped server segment that includes the plugin name: `mcp__plugin_<plugin-name>_<server-name>__<tool>`. A matcher written against the bare server key never fires for these tools. For a plugin named `my-plugin` that bundles a server under the key `db`, a `query` tool appears as `mcp__plugin_my-plugin_db__query`, so the matcher for every tool from that server is `mcp__plugin_my-plugin_db__.*`. Use the same scoped tool name in a handler's [`if` field](#common-fields). See [Plugin-provided MCP servers](/docs/en/mcp#plugin-provided-mcp-servers) for how the scoped name is built.

This example logs all memory server operations and validates write operations from any MCP server:

```json theme={null}
{
  "hooks": {
    "PreToolUse": [
      {
        "matcher": "mcp__memory__.*",
        "hooks": [
          {
            "type": "command",
            "command": "echo 'Memory operation initiated' >> ~/mcp-operations.log"
          }
        ]
      },
      {
        "matcher": "mcp__.*__write.*",
        "hooks": [
          {
            "type": "command",
            "command": "/home/user/scripts/validate-mcp-write.py"
          }
        ]
      }
    ]
  }
}
```

#### Match Monitor commands

A [`PreToolUse`](#pretooluse) or [`PermissionRequest`](#permissionrequest) hook with a `Bash` matcher also runs on shell commands Claude starts with the [Monitor tool](/docs/en/tools-reference#monitor-tool), but its `allow` and [`updatedInput`](#pretooluse-decision-control) have no effect on them. Requires Claude Code v2.1.314 or later. Matchers such as `Bash|PowerShell`, `^Bash$`, and `Bash.*` are `Bash` matchers too. A hook with a `Bash` matcher doesn't run for a [WebSocket watch](/docs/en/tools-reference#websocket-source), and a `PostToolUse` hook with one doesn't run for Monitor.

A hook that runs for a Monitor command can deny it or have Claude Code ask you about it. To allow or rewrite the command, switch from a `Bash` matcher to one that includes Monitor:

| Matcher | Tool named in [`if`](#common-fields) | What the hook gets | `allow` and `updatedInput` |
| :- | :- | :- | :- |
| Includes Monitor, such as `Bash\|Monitor` or `.*`, or omitted | Monitor, as in `Monitor(tail *)`, or no `if` field | The Monitor call's own input | Apply |
| Includes Monitor, or omitted | Bash | The Monitor call's own input | No effect |
| A `Bash` matcher without Monitor | Bash, as in `Bash(tail *)`, or no `if` field | A Bash call | No effect |
| A `Bash` matcher without Monitor | Monitor | The hook doesn't run | n/a |

A `Monitor(tail *)` condition follows [Bash command matching](#bash-if-matching).

### Hook handler fields

Each object in the inner `hooks` array is a hook handler: the shell command, HTTP endpoint, MCP tool, LLM prompt, or agent that runs when the matcher matches. There are five types:

* **[Command hooks](#command-hook-fields)** (`type: "command"`): run a shell command. Your script receives the event's [JSON input](#hook-input-and-output) on stdin and communicates results back through exit codes and stdout.
* **[HTTP hooks](#http-hook-fields)** (`type: "http"`): send the event's JSON input as an HTTP POST request to a URL. The endpoint communicates results back through the response body using the same [JSON output format](#json-output) as command hooks.
* **[MCP tool hooks](#mcp-tool-hook-fields)** (`type: "mcp_tool"`): call a tool on a configured [MCP server](/docs/en/mcp).
* **[Prompt hooks](#prompt-and-agent-hook-fields)** (`type: "prompt"`): send a prompt to a Claude model for single-turn evaluation. The model returns its decision as JSON. See [Prompt-based hooks](#prompt-based-hooks).
* **[Agent hooks](#prompt-and-agent-hook-fields)** (`type: "agent"`): spawn a subagent that can use tools like Read, Grep, and Glob to verify conditions before returning a decision. Agent hooks are experimental and may change. See [Agent-based hooks](#agent-based-hooks).

When an event fires, its matching hooks run in parallel. If more than 12 of them are prompt or agent hooks, 12 of those run at once and the rest start as running ones finish. Each waiting hook's [`timeout`](#common-fields) starts counting when that hook starts.

If you define the same handler in more than one settings file, it runs once. A plugin's or skill's copy of the same handler stays separate.

Handlers run in the current directory with Claude Code's environment. If the current directory no longer exists, for example a worktree or temp directory that another shell deleted mid-session, Claude Code runs command hooks from the first of these that still exists: the directory the session started in, the project root, your home directory, or the system temp directory. Claude Code records a warning naming the fallback directory in the [debug log](#debug-hooks). For a worktree session that you start from the desktop app, see [What worktrees share with the main checkout](/docs/en/worktrees#what-worktrees-share-with-the-main-checkout).

The `$CLAUDE_CODE_REMOTE` environment variable is `"true"` in remote web environments and not set in the local CLI. Claude Code v2.1.199 and later sets [`$CLAUDE_CODE_BRIDGE_SESSION_ID`](/docs/en/env-vars) to the [Remote Control](/docs/en/remote-control) session ID while the local session has an active Remote Control connection.

#### Common fields

These fields apply to all hook types:

| Field | Required | Description |
| :- | :- | :- |
| `type` | yes | `"command"`, `"http"`, `"mcp_tool"`, `"prompt"`, or `"agent"` |
| `if` | no | [Permission rule syntax](/docs/en/permissions#permission-rule-syntax) to filter when this hook runs, such as `"Bash(git *)"` or `"Edit(*.ts)"`. See [which tools accept a pattern](/docs/en/hooks-guide#filter-by-tool-name-and-arguments-with-the-if-field). See the [Bash matching table](#bash-if-matching) for how Bash patterns evaluate against subcommands, `$()`, and backticks. Only evaluated on `PreToolUse`, `PostToolUse`, `PostToolUseFailure`, `PermissionRequest`, `PermissionDenied`, and `PreSkillShellCommand`. On other events, a hook with `if` set doesn't run |
| `timeout` | no | Seconds before canceling. See [Timeouts](#timeouts) for the defaults and for async hooks |
| `statusMessage` | no | Custom spinner message displayed while the hook runs |
| `once` | no | If `true`, Claude Code can remove the hook after a successful run. On a tool event, match one tool's name, such as `Bash`. After a synchronous run fails, times out, or exits with code 2, the hook runs again on the next matching event. On v2.1.359 or later, a `command` hook also runs again after a JSON block or deny [decision](#decision-control). Only honored in [skill frontmatter](#hooks-in-skills-and-agents) |

The `if` field holds exactly one permission rule. There is no `&&`, `||`, or list syntax for combining rules; to apply multiple conditions, define a separate hook handler for each.

In an `if` condition for a file tool, a `dir/**` pattern such as `"Edit(src/**)"` matches only the `src` directory in the working directory and the files under it. To match a directory named `src` at any depth, write `"Edit(**/src/**)"`.

#### How `if` patterns match Bash commands

For Bash patterns in the [`if` field](#common-fields), whether your hook command runs depends on the shape of the pattern and the Bash command Claude is invoking. Leading `VAR=value` assignments are stripped before matching.

| `if` pattern | Bash command | Hook runs? | Why |
| :- | :- | :- | :- |
| `Bash(git *)` | `FOO=bar git push` | yes | leading assignments are stripped; `git push` matches |
| `Bash(git *)` | `npm test && git push` | yes | each subcommand is checked; `git push` matches |
| `Bash(rm *)` | `echo $(rm -rf /)` | yes | commands inside `$()` and backticks are checked; `rm -rf /` matches |
| `Bash(rm *)` | `echo $(date)` | no | no subcommand matches `rm *` |
| `Bash(git push *)` | `echo $(date)` | yes | patterns that specify more than the command name run the hook anyway on `$()`, backticks, or `$VAR` |

When Claude Code can't split the Bash input into subcommands, it runs your hook without applying the pattern. Because the `if` filter is best-effort, use the [permission system](/docs/en/permissions) rather than a hook to enforce an allow or deny.

#### Command hook fields

In addition to the [common fields](#common-fields), command hooks accept these fields:

| Field | Required | Description |
| :- | :- | :- |
| `command` | yes | Shell command to execute. With `args`, the executable to spawn directly. See [Exec form and shell form](#exec-form-and-shell-form) |
| `args` | no | Argument list. When present, `command` is resolved as an executable and spawned directly with `args` as the argument vector, with no shell involved. See [Exec form and shell form](#exec-form-and-shell-form) |
| `async` | no | If `true`, runs in the background without blocking. Ignored on [`Interrupt`](#interrupt). See [Run hooks in the background](#run-hooks-in-the-background) |
| `asyncRewake` | no | If `true`, runs in the background and wakes Claude on exit code 2. The hook's stderr, or stdout if stderr is empty, is shown to Claude as a [system reminder](/docs/en/glossary#system-reminder) so it can react to a long-running background failure. Ignored on `Interrupt` |
| `shell` | no | Shell to use for this hook. The value `"bash"` runs the command in Git Bash on Windows and in `sh` on macOS and Linux, and `"powershell"` runs it in PowerShell. Defaults to `"bash"`, or to `"powershell"` on Windows when Git Bash isn't installed. Does not require `CLAUDE_CODE_USE_POWERSHELL_TOOL` since hooks spawn PowerShell directly. Ignored when `args` is set |
| `onFailure` | no | Whether the action that triggered the hook goes ahead when the hook fails: `"continue"` or `"block"`. See [Block the action when a hook fails](#block-the-action-when-a-hook-fails) for `"block"` and for leaving the field unset. Requires Claude Code v2.1.295 or later |

##### Exec form and shell form

A command hook runs as exec form when `args` is set, and shell form when `args` is omitted. Set `args` whenever the hook references a [path placeholder](#reference-scripts-by-path), since each element is passed as one argument with no quoting. Omit `args` when you need shell features like pipes or `&&`, or when neither concern applies.

**Exec form** runs when `args` is present. Claude Code resolves `command` as an executable on `PATH` and spawns it directly with `args` as the argument vector. There is no shell, so each `args` element is one argument exactly as written, and path placeholders like `${CLAUDE_PLUGIN_ROOT}` are substituted into `command` and into each `args` element as plain strings.

**Shell form** runs when `args` is absent. The `command` string is passed to a shell: `sh -c` on macOS and Linux, Git Bash on Windows, or PowerShell when Git Bash isn't installed. Set the `shell` field to choose explicitly. The shell tokenizes the string, expands variables, and interprets pipes, `&&`, redirects, and globs.

> [!NOTE]
>
> On Windows, exec form requires `command` to resolve to a real executable such as a `.exe`. The `.cmd` and `.bat` shims that npm, npx, eslint, and other tools install in `node_modules/.bin` are not executables and can't be spawned without a shell. To run them in exec form, invoke the underlying script with `node` directly, for example `"command": "node", "args": ["${CLAUDE_PLUGIN_ROOT}/node_modules/eslint/bin/eslint.js"]`. The `node` plus script-path pattern works on every platform because `node.exe` is a real binary. To run a `.cmd` or `.bat` shim by name, use shell form.

This example runs a Node script bundled with a plugin. Exec form passes the resolved script path as one argument with no quoting:

```json theme={null}
{
  "type": "command",
  "command": "node",
  "args": ["${CLAUDE_PLUGIN_ROOT}/scripts/format.js", "--fix"]
}
```

The equivalent shell form needs quoting to handle paths with spaces or special characters:

```json theme={null}
{
  "type": "command",
  "command": "node \"${CLAUDE_PLUGIN_ROOT}\"/scripts/format.js --fix"
}
```

Exec form and shell form support the same [path placeholders](#reference-scripts-by-path). In either form, your script can read the `CLAUDE_PROJECT_DIR` environment variable. A plugin's hook scripts can also read the `CLAUDE_PLUGIN_ROOT` and `CLAUDE_PLUGIN_DATA` variables.

Plugin hooks additionally substitute [`${user_config.*}`](/docs/en/plugins/manifest-reference#user-configuration) values, in exec form only: the value is substituted into `command` and into each `args` element as a plain string, so no shell re-parses it.

A shell-form plugin hook whose `command` references `${user_config.*}` fails with an [error](/docs/en/errors#plugin-command-references-user-config) instead of running. To use an option value from a shell-form hook, read the `$CLAUDE_PLUGIN_OPTION_<KEY>` environment variable, such as `$CLAUDE_PLUGIN_OPTION_WEBHOOK_URL` for a `webhook_url` option, or set `args` to switch the hook to exec form. Before v2.1.207, shell-form plugin hook commands also substituted `${user_config.*}`.

> [!NOTE]
>
> In exec form, `command` is the executable name or path only. If `command` is a bare name with no path separator and contains whitespace alongside `args`, Claude Code logs a warning because the spawn will fail: there is no executable named `node script.js`. Move the extra tokens into `args`. Absolute paths with spaces, such as `C:\Program Files\nodejs\node.exe`, are a single valid executable and don't trigger the warning.

#### HTTP hook fields

In addition to the [common fields](#common-fields), HTTP hooks accept these fields:

| Field | Required | Description |
| :- | :- | :- |
| `url` | yes | URL to send the POST request to. If the [Bash sandbox](/docs/en/sandboxing) is on, add the URL's host to [`sandbox.network.allowedDomains`](/docs/en/settings-reference#sandbox-network-alloweddomains) |
| `headers` | no | Additional HTTP headers as key-value pairs. Values support environment variable interpolation using `$VAR_NAME` or `${VAR_NAME}` syntax. Only variables listed in `allowedEnvVars` are resolved |
| `allowedEnvVars` | no | List of environment variable names that may be interpolated into header values. References to unlisted variables are replaced with empty strings. Required for any env var interpolation to work |
| `onFailure` | no | Whether the action that triggered the hook goes ahead when the hook fails: `"continue"` or `"block"`. See [Block the action when a hook fails](#block-the-action-when-a-hook-fails) for `"block"` and for leaving the field unset. Requires Claude Code v2.1.295 or later |

Claude Code sends the hook's [JSON input](#hook-input-and-output) as the POST request body with `Content-Type: application/json`. The response body uses the same [JSON output format](#json-output) as command hooks.

Error handling differs from command hooks; see [HTTP response handling](#http-response-handling).

This example sends each `PreToolUse` event for the Bash tool to a service that checks the command, authenticating with a token from the `MY_TOKEN` environment variable:

```json theme={null}
{
  "hooks": {
    "PreToolUse": [
      {
        "matcher": "Bash",
        "hooks": [
          {
            "type": "http",
            "url": "https://hooks.example.com/pre-tool-use",
            "timeout": 30,
            "headers": {
              "Authorization": "Bearer $MY_TOKEN"
            },
            "allowedEnvVars": ["MY_TOKEN"]
          }
        ]
      }
    ]
  }
}
```

#### MCP tool hook fields

In addition to the [common fields](#common-fields), MCP tool hooks accept these fields:

| Field | Required | Description |
| :- | :- | :- |
| `server` | yes | Name of a configured MCP server. For a [plugin-bundled server](/docs/en/mcp#plugin-provided-mcp-servers), this is the scoped name `plugin:<plugin-name>:<server-name>`, such as `plugin:my-plugin:db`, not the bare server key |
| `tool` | yes | Name of the tool to call on that server |
| `input` | no | Arguments passed to the tool. String values support `${path}` substitution from the hook's [JSON input](#hook-input-and-output), such as `"${tool_input.file_path}"` |
| `onFailure` | no | `"continue"` or `"block"`. See [Block the action when a hook fails](#block-the-action-when-a-hook-fails) |

This example calls the `security_scan` tool on the `my_server` MCP server after each Write or Edit tool call, passing the edited file's path:

```json theme={null}
{
  "hooks": {
    "PostToolUse": [
      {
        "matcher": "Write|Edit",
        "hooks": [
          {
            "type": "mcp_tool",
            "server": "my_server",
            "tool": "security_scan",
            "input": { "file_path": "${tool_input.file_path}" }
          }
        ]
      }
    ]
  }
}
```

##### How the tool's result is read

To block an action or [add context for Claude](#add-context-for-claude), have the MCP tool return a single text content item containing only a [JSON output](#json-output) object.

If the tool returns `isError: true`, the hook produces a non-blocking error and execution continues. To block the action instead, set [`onFailure: "block"`](#block-the-action-when-a-hook-fails).

If a hook error contains one of these messages, Claude Code couldn't read the tool's answer, so the hook gave no verdict:

```text theme={null}
MCP tool "security_scan" on server "my_server" gave no answer that could be read, because a message from the server was too large, so this hook gave no verdict. If this keeps happening, the tool must send a smaller answer.
MCP tool "security_scan" on server "my_server" answered without its text, which happens when a result is too large, so this hook gave no verdict. If this keeps happening, the tool must send a smaller answer.
```

On `PreToolUse`, Claude Code refuses the tool call the hook was checking. On other events such as `UserPromptSubmit`, `PostToolUse`, and `Stop`, the error is [non-blocking](#exit-code-output).

If the error keeps appearing, return less data from the tool, or change the hook's [`tool` or `input`](#mcp-tool-hook-fields) so the answer is smaller.

##### When the server is still connecting

On events where a hook can block or change the result, such as `PreToolUse` or `Stop`, Claude Code waits for a connecting server before it calls the tool, for at most [`MCP_TIMEOUT`](/docs/en/env-vars) and within the hook's own [`timeout`](#common-fields). On observational events, such as `Notification` or `SessionEnd`, it doesn't wait.

A server showing the [`cached` status](/docs/en/mcp#server-status-detail) connects when the hook calls its tool. If the server isn't connected at that point, the hook [fails](#block-the-action-when-a-hook-fails). The hook doesn't start an OAuth flow, so [authenticate the server from `/mcp`](/docs/en/mcp#authenticate-with-remote-mcp-servers) first.

##### Events that fire before MCP servers are available

`SessionStart` at launch, including with `--continue` or `--resume`, and every `Setup` event fire before the session's MCP servers are available to hooks. Claude Code skips their `mcp_tool` hooks without calling the tool, and the [debug log](#debug-hooks) records `mcp_tool hooks are not available for the 'SessionStart' hook event (no MCP client context)`, or the same message naming `Setup`. When `SessionStart` fires again later in the session, after `/clear` or a compaction, its `mcp_tool` hooks run. For anything the session needs at launch, use a `type: "command"` hook on `SessionStart` instead.

#### Prompt and agent hook fields

In addition to the [common fields](#common-fields), prompt and agent hooks accept these fields:

| Field | Required | Description |
| :- | :- | :- |
| `prompt` | yes | Prompt text to send to the model. Use `$ARGUMENTS` as a placeholder for the hook input JSON. Escape with a backslash to include literal text: `\$1.00` renders as `$1.00` |
| `model` | no | Model to use for evaluation. Defaults to the model Claude Code uses for [background functionality](/docs/en/model-config#environment-variables) |

### Reference scripts by path

Use these placeholders to reference hook scripts relative to the project or plugin root, regardless of the working directory when the hook runs:

* `${CLAUDE_PROJECT_DIR}`: the directory the session started in, which is the worktree when you start with the [`--worktree` flag](/docs/en/worktrees#start-claude-in-a-worktree). Claude Code also sets this variable in the environment of [stdio MCP servers](/docs/en/mcp#option-3-add-a-local-stdio-server) and plugin LSP servers. On v2.1.345 or later, after you run [`/cd`](/docs/en/permissions#move-the-session-to-another-directory), command hooks defined only in the new directory's settings get that directory.
* `${CLAUDE_PLUGIN_ROOT}`: the plugin's installation directory, for scripts bundled with a [plugin](/docs/en/plugins/overview). See [plugin environment variables](/docs/en/plugins/manifest-reference#environment-variables) for how the path behaves across updates.
* `${CLAUDE_PLUGIN_DATA}`: the plugin's [persistent data directory](/docs/en/plugins/components#path-variables-and-persistent-data), for dependencies and state that should survive plugin updates.

> [!NOTE]
>
> **Worktrees are different.** If Claude enters a [worktree](/docs/en/worktrees) during the session, Claude Code keeps `${CLAUDE_PROJECT_DIR}` where it was and passes the worktree path to your hooks a different way:
>
> * **`${CLAUDE_PROJECT_DIR}` remains the same**: it still points at the directory the session started in, so a command such as `${CLAUDE_PROJECT_DIR}/.claude/hooks/check-style.sh` still runs the script there.
> * **`cwd` follows Claude**: the `cwd` field in the hook's [input JSON](#common-input-fields) is the worktree root after Claude enters a worktree, and the new directory after Claude runs `cd`. Read it when a hook needs to know which directory Claude is working in.
>
> For a worktree session that you start from the desktop app, see [What worktrees share with the main checkout](/docs/en/worktrees#what-worktrees-share-with-the-main-checkout) for where `${CLAUDE_PROJECT_DIR}` points.

Prefer [exec form](#exec-form-and-shell-form) for any hook that references a path placeholder. In shell form, wrap each placeholder in double quotes.

> [tab] Project scripts
>
> This example uses `${CLAUDE_PROJECT_DIR}` to run a style checker from the project's `.claude/hooks/` directory after any Write or Edit tool call:
>
> ```json theme={null}
> {
>   "hooks": {
>     "PostToolUse": [
>       {
>         "matcher": "Write|Edit",
>         "hooks": [
>           {
>             "type": "command",
>             "command": "${CLAUDE_PROJECT_DIR}/.claude/hooks/check-style.sh",
>             "args": []
>           }
>         ]
>       }
>     ]
>   }
> }
> ```

> [tab] Plugin scripts
>
> Define plugin hooks in `hooks/hooks.json` with an optional top-level `description` field. When a plugin is enabled, its hooks merge with your user and project hooks.
>
> This example runs a formatting script bundled with the plugin:
>
> ```json theme={null}
> {
>   "description": "Automatic code formatting",
>   "hooks": {
>     "PostToolUse": [
>       {
>         "matcher": "Write|Edit",
>         "hooks": [
>           {
>             "type": "command",
>             "command": "${CLAUDE_PLUGIN_ROOT}/scripts/format.sh",
>             "args": [],
>             "timeout": 30
>           }
>         ]
>       }
>     ]
>   }
> }
> ```
>
> See the [plugin components reference](/docs/en/plugins/components#hooks) for details on creating plugin hooks.

### Hooks in skills and agents

In addition to settings files and plugins, hooks can be defined directly in [skills](/docs/en/skills) and [subagents](/docs/en/sub-agents) using frontmatter, in the same configuration format as settings-based hooks. How long Claude Code keeps them registered depends on the component:

* **Subagent hooks**: Claude Code runs them only while that subagent is running and removes them when it finishes. Claude Code converts a `Stop` hook here to `SubagentStop`, the event it fires when a subagent completes.
* **Skill hooks**: these don't run before you or Claude invoke the skill. They're removed when you exit or leave the conversation with a command such as `/clear` or `/resume`. To remove one sooner, see [`once`](#common-fields).

This skill defines a `PreToolUse` hook that matches `Bash` and runs a security validation script:

```yaml theme={null}
---
name: secure-operations
description: Perform operations with security checks
hooks:
  PreToolUse:
    - matcher: "Bash"
      hooks:
        - type: command
          command: '"${CLAUDE_PROJECT_DIR}"/scripts/security-check.sh'
---
```

Subagents use the same format in their YAML frontmatter.

Frontmatter hooks in a project skill follow the same [workspace trust rule as hooks in settings files](#workspace-trust), so they can run under `-p` in a folder you haven't trusted.

Frontmatter hooks in a project subagent run only after you accept the [workspace trust dialog](/docs/en/permissions#project-allow-rules-and-workspace-trust) for the folder the agent file came from. A `-p` session doesn't count as accepting it. [What runs before you trust a folder](/docs/en/permissions#what-runs-before-you-trust-a-folder) compares this with the settings-file rule, and the subagents page lists [which scopes are exempt](/docs/en/sub-agents#hooks-in-subagent-frontmatter).

#### Limits on skill hooks

When a skill's frontmatter hooks don't fire after you or Claude invoke the skill, run [`/hooks`](#the-%2Fhooks-menu) in that session. If it lists them, see [Hook not firing](/docs/en/hooks-guide#hook-not-firing). If it lists none of them, the skill may be under a plugin-only lock or past a hook limit, and runs without any of its frontmatter hooks. Check for each case:

* **Plugin-only lock**: if you're in an organization, your administrator can lock hooks to plugins and managed settings with the [`strictPluginOnlyCustomization`](/docs/en/settings-reference#strictpluginonlycustomization-hooks) managed setting. A skill keeps its frontmatter hooks under that lock only if it's a plugin skill, a [bundled skill](/docs/en/skills#bundled-skills), or a skill in the [managed settings directory](/docs/en/managed-settings#delivery-mechanisms). The hooks in your own settings files don't run either.
  * **Check**: type `/status` in a Claude Code session. If the [`Setting sources` line](/docs/en/settings#check-what-your-organization-enforces) includes `Enterprise managed settings`, ask your administrator whether `strictPluginOnlyCustomization` locks hooks.
  * **Fix**: move the skill into a [plugin](/docs/en/plugins/create#convert-an-existing-claude-setup), because plugin skills keep their frontmatter hooks. List the plugin in a [marketplace](/docs/en/plugins/create-marketplace#create-a-marketplace), then install it from there. If Claude Code refuses the marketplace with [`is blocked by enterprise policy`](/docs/en/plugins/troubleshooting#marketplace-source-is-blocked-by-enterprise-policy), ask your administrator to allow that marketplace.
* **Hook limit**: in Claude Code v2.1.304 or later, each source of skills has its own limit per session. Your project, your personal skills folder, and each plugin count as separate sources. The skills from one source can register at most 1,024 hooks. Those hooks' matchers can total at most 16,384 characters. A matcher with several hooks under it counts once for each hook.
  * **Check**: repeat the session where the hook didn't fire, with debug logging on:
    1. Start a new session from your shell with `claude --debug`. In the Desktop app, type [`/debug`](/docs/en/commands#all-commands) first in a new local session instead.
    2. Invoke the same skills in the same order, including the ones Claude invoked, because both totals build up skill by skill. Ask Claude to invoke any skill you can't type as a command.
    3. Search the [debug log](#debug-hooks) for `registers none of its hooks`. A line containing that text names the skill that went past the limit.
  * **Fix**: declare fewer hooks or shorter matchers in that skill or in the other skills from its source, then start a new session. If those skills aren't yours to edit, ask their author for that change. Until then, start a new session and invoke the skill you need before any other skill from its source.

If neither case is yours, check for [frontmatter that didn't parse](/docs/en/skills#skill-not-triggering).

### The `/hooks` menu

Type `/hooks` in a terminal session to open a read-only browser for your configured hooks. Select a hook to see the full text of what it runs and where it's defined, such as the path of its settings file or the name of its plugin.

To browse all hook events, including ones with no hooks configured, select `All events` at the end of the list.

### Disable or remove hooks

To remove a hook defined in a settings file, delete its entry from that file.

To temporarily disable all hooks without removing them, set `"disableAllHooks": true` in your settings file. Claude Code reads the value left after [settings precedence](/docs/en/settings#settings-precedence) applies, so a `"disableAllHooks": false` in a project's `.claude/settings.json` overrides a `true` in your user settings. To turn hooks off for one run whatever the project's settings say, pass `--settings '{"disableAllHooks": true}'`, which takes precedence over project and local settings. There is no way to disable an individual hook while keeping it in the configuration.

The `disableAllHooks` setting respects the managed settings hierarchy. If an administrator has configured hooks through managed policy settings, `disableAllHooks` set in user, project, or local settings can't disable those managed hooks. Only `disableAllHooks` set at the managed settings level can disable managed hooks. For the full reach of each level, see [`disableAllHooks`](/docs/en/settings-reference#disableallhooks).

Direct edits to hooks in settings files are normally picked up automatically by the file watcher.

## Hook input and output

Command hooks receive JSON data via stdin and communicate results through exit codes, stdout, and stderr. HTTP hooks receive the same JSON as the POST request body and communicate results through the HTTP response body. This section covers fields and behavior common to all events. Each event's section under [Hook events](#hook-events) includes its specific input schema and decision control options.

On macOS and Linux, command hooks run in their own session without a controlling terminal. The hook process and any child processes can't open `/dev/tty` or send escape sequences directly to the Claude Code interface. To show the user a message, return the [`systemMessage` field](#json-output), which some events discard or deliver elsewhere. To trigger a desktop notification, set a window title, or ring the bell, return [`terminalSequence`](#emit-terminal-notifications) instead.

### Common input fields

Hook events receive these fields as JSON, in addition to event-specific fields documented in each [hook event](#hook-events) section. For command hooks, this JSON arrives via stdin. For HTTP hooks, it arrives as the POST request body.

| Field | Description |
| :- | :- |
| `session_id` | Current session identifier |
| `prompt_id` | UUID identifying the user prompt currently being processed. Matches the [`prompt.id` attribute on OpenTelemetry events](/docs/en/monitoring-usage#event-correlation-attributes), so you can correlate hook output with telemetry. Absent until the first user input |
| `transcript_path` | Path to conversation JSON. The file may not yet include the current turn's most recent messages when a hook fires. To read the turn's final assistant text, use the `last_assistant_message` field on [Stop](#stop) and [SubagentStop](#subagentstop) |
| `cwd` | Current working directory when the hook is invoked |
| `session_root_dir` | Absolute path of the directory that the session works from, such as its [worktree](/docs/en/worktrees). It stays the same after Claude runs `cd`. Claude can move the session itself, so this field doesn't show that you approved the directory. If your hook blocks based on this field, also block when it's absent, such as on earlier versions. For a subagent's own worktree, read `cwd`. Requires Claude Code v2.1.359 or later |
| `scratchpad_dir` | Path to the session's [scratchpad directory](/docs/en/claude-directory#session-scratchpad-directory), where Claude keeps temporary working files. Absent when the session has no scratchpad or the temp directory is unavailable. Requires Claude Code v2.1.257 or later |
| `permission_mode` | Current [permission mode](/docs/en/permissions#permission-modes): `"default"`, `"plan"`, `"acceptEdits"`, `"auto"`, `"dontAsk"`, or `"bypassPermissions"`. The mode labeled **Manual** arrives as `"default"`, never as `"manual"`, so scripts that match `"default"` keep working. Not all events receive this field. Check the JSON example in each [hook event](#hook-events) section |
| `effort` | Object whose `level` is the [effort level](/docs/en/model-config#adjust-effort-level) setting when the hook runs, including a skill's, subagent's, or `ultrathink` level: `"low"`, `"medium"`, `"high"`, `"xhigh"`, or `"max"`. Present for `PreToolUse`, `PostToolUse`, `Stop`, `SubagentStop`, and other events with a tool-use context, on models with effort. If the model doesn't support your level, `level` is the level that ran. A level you changed can show here before it [starts](/docs/en/model-config#when-a-new-effort-level-starts). `$CLAUDE_EFFORT` holds the same level. |
| `model` | ID of the model in use, such as `"claude-opus-4-8"` or `"claude-opus-4-6[1m]"`. Inside a subagent, the subagent's model. Present for events such as `PreToolUse`, `PostToolUse`, `PermissionRequest`, `Stop`, and `SubagentStop` on Claude Code v2.1.345 or later. |
| `context_window` | Object whose `context_window_size` field is the model's context window in tokens, such as `200000` or `1000000`. The [auto-compact window](/docs/en/model-config#context-window-and-auto-compaction) can be smaller. Present for events such as `PreToolUse`, `PostToolUse`, `PermissionRequest`, `Stop`, and `SubagentStop` on Claude Code v2.1.345 or later. |
| `hook_event_name` | Name of the event that fired |

`agent_id` and `agent_type` tell your script which agent a hook fired in, such as a subagent, an [in-process teammate](/docs/en/agent-teams#choose-a-display-mode), or the agent you chose with `--agent`:

| Field | Description |
| :- | :- |
| `agent_id` | Unique identifier for the subagent or in-process teammate the hook fires in. |
| `agent_type` | Agent name (for example, `"Explore"` or `"security-reviewer"`). Present when the session uses `--agent` or the hook fires inside a subagent. For subagents, the subagent's type takes precedence over the session's `--agent` value. See [SubagentStart](#subagentstart) for the values custom and plugin subagents report and how to write a matcher against a plugin-scoped name. |

[SessionStart](#sessionstart-input) hooks can also receive a `model` field. [PreModelSwitch](#premodelswitch) and [PostModelSwitch](#postmodelswitch) hooks receive `from_model` and `to_model` instead, so use a PostModelSwitch hook to follow the model as it changes during a session.

For example, a `PreToolUse` hook for a Bash command receives this on stdin:

```json theme={null}
{
  "session_id": "abc123",
  "prompt_id": "550e8400-e29b-41d4-a716-446655440000",
  "transcript_path": "/home/user/.claude/projects/.../transcript.jsonl",
  "cwd": "/home/user/my-project",
  "scratchpad_dir": "/tmp/claude-1000/.../scratchpad",
  "permission_mode": "default",
  "hook_event_name": "PreToolUse",
  "tool_name": "Bash",
  "tool_input": {
    "command": "npm test",
    "description": "Run test suite",
    "timeout": 120000,
    "run_in_background": false
  },
  "tool_use_id": "toolu_01ABC123..."
}
```

The `tool_name`, `tool_input`, and `tool_use_id` fields are event-specific.

#### Environment variables a hook inherits

A hook process inherits the parent environment. Claude Code removes variables from it, including these:

* The [`OTEL_*` exporter variables](/docs/en/monitoring-usage#administrator-configuration)
* [`CLAUDE_CODE_OAUTH_TOKEN`](/docs/en/env-vars#what-the-subprocess-environment-scrub-removes), which hooks from some official Anthropic plugins can get as `ANTHROPIC_AUTH_TOKEN`
* For most hooks, the [variables that the environment scrub removes](/docs/en/env-vars#what-the-subprocess-environment-scrub-removes) when you set `CLAUDE_CODE_SUBPROCESS_ENV_SCRUB` to `1`

In a session that [gets the HIPAA configuration](/docs/en/hipaa-setup#check-how-developers-sign-in-and-connect), Claude Code also [removes Anthropic credentials](/docs/en/hipaa-setup#anthropic-credentials-in-commands-hooks-and-mcp-servers) from the hook's environment.

### Exit code output

When your hook's run finishes, Claude Code uses its exit code to decide whether to continue with the action that triggered it, such as a tool call or a prompt:

* **Success**: your hook exits 0. Claude Code applies any [JSON output](#json-output) fields your hook printed, and the action goes ahead unless those fields block or deny it. [Hooks that start a background process](#hooks-that-start-a-background-process) covers the exception.
* **Blocking error**: your hook exits 2. On [events that can block](#exit-code-2-behavior-per-event), Claude Code stops the action.
* **Non-blocking error**: your hook exits with any other code, or fails in some other way, such as failing to start or printing invalid JSON. The action proceeds unless the hook is one [whose failure blocks the action](#block-the-action-when-a-hook-fails), such as a hook with its `onFailure` field set to `"block"`. When a `PreToolUse` hook fails and the call proceeds, look for a `<hook name> hook failed` notice in the terminal transcript.

What your hook prints to stdout can change the outcome. For example, when a `PreToolUse` hook exits 1 but prints JSON that passes validation, that JSON can still decide what happens.

The following table shows the outcome on an event such as `PreToolUse` for each combination of stdout and exit code:

| Stdout | Exit 0 | Exit 2 | Any other exit code |
| :- | :- | :- | :- |
| JSON object that passes [schema validation](#json-output) | Success. The fields apply | Blocking error. Claude Code still reads the fields, but a `PreToolUse` call stays blocked even if you return `"allow"` or `continue: false`. For other events, see [Exit code 2](#exit-code-2) | Success. Claude Code ignores the exit code, and the fields alone decide. For hooks [whose failure blocks the action](#block-the-action-when-a-hook-fails), the run counts as a failure instead |
| JSON that [can't be parsed](#exit-code-0) or fails schema validation | Non-blocking error. The notice carries the parse or validation message | Blocking error. Your stderr is the reason | Non-blocking error. The notice carries the parse or validation message |
| [Plain text](#exit-code-0), or nothing | Success | Blocking error. Your stderr is the reason | Non-blocking error |

Some events have their own rules:

* **`WorktreeCreate`**: any non-zero exit code makes worktree creation fail, whatever your JSON says.
* **`WorktreeRemove`**: any non-zero exit code makes worktree removal fail if the directory still exists afterward.
* **`Stop`, `SubagentStop`, `TaskCompleted`, `TeammateIdle`, and a plugin's `UserPromptSubmit` hook**: when stdout is blank and stderr contains `No such file` or `can't open` in any letter case, Claude Code assumes a missing script, so exit 2 is a non-blocking error. Correct the script path if it's wrong. Otherwise, print [`decision: "block"` JSON with a `reason`](#decision-control) on stdout and exit 0.
* **`Elicitation` and `ElicitationResult`**: Claude Code applies your `hookSpecificOutput` when your hook exits 0, and ignores it on any other exit code.
* **Events that discard hook output, such as `StopFailure`**: Claude Code ignores your JSON on any exit code, apart from side-effect fields like `terminalSequence`, which still fire.

To check what exit code 2 does on your event, see [Exit code 2 behavior per event](#exit-code-2-behavior-per-event). To check which decision fields it honors, see [Decision control](#decision-control).

#### Exit code 0

Exit 0 means success, and is the intended exit code when you print JSON for structured control. When your hook exits 0 but prints JSON that can't be parsed or fails [schema validation](#json-output), the action goes ahead unless the hook is one [whose failure blocks the action](#block-the-action-when-a-hook-fails). Instead of a success with your fields applied, the run is a [non-blocking error](#exit-code-output).

If you see a parse or validation message under a `<hook name> hook failed` notice, use it to fix your output. For a hook that isn't [async](#how-async-hooks-execute), your stdout counts as [JSON output](#json-output) only when you print one JSON object, on one line or several, with nothing around it but whitespace. Claude Code reads any other stdout as plain text or a parse failure:

* **Output that isn't wrapped in `{` and `}`**: plain text. A JSON array and a quoted JSON string are plain text by this rule.
* **Two or more lines that each parse as JSON on their own, the first starting with `{` and the last ending with `}`**: plain text when no line is a JSON output object that sets a field. When one line is, the output is a parse failure, so print that object with nothing else on stdout.
* **Anything else that starts with `{` and ends with `}` but isn't valid JSON**: a parse failure.

On these events, your plain-text stdout reaches Claude or the compaction summary:

* **`UserPromptSubmit`, `UserPromptExpansion`, `SessionStart`, and `PostModelSwitch`**: Claude Code adds plain-text stdout as context that Claude can see and act on. It doesn't add stdout it failed to parse.
* **`PreCompact`**: your stdout becomes [instructions for the compaction summary](#precompact-output)

Claude never sees stderr from a hook that exits 0. To read it yourself on events such as `PreToolUse`, enable [debug logging](#debug-hooks). To surface a warning to Claude from a `PostToolUse` or `PostToolUseFailure` hook, exit 2 instead so [Claude sees the stderr](#exit-code-2-behavior-per-event) even though the tool already ran.

#### Exit code 2

Exit with code 2 to block the action. On [events that can block](#exit-code-2-behavior-per-event), Claude Code stops the action: a `PreToolUse` hook blocks the tool call, for example, and a `UserPromptSubmit` hook rejects the prompt.

The message that comes with the block is your hook's stderr. If your hook also printed JSON that makes a blocking decision, Claude Code uses that decision's reason instead.

Exit code 2 still blocks with most JSON your hook prints:

* **JSON that sets `continue: false`**: on events such as `Stop` and `SubagentStop`, the field takes precedence over exit code 2, so Claude or the subagent ends its turn. To keep Claude or the subagent working, leave the field out. On `PreToolUse`, the tool call stays blocked with or without the field.
* **Other JSON that passes schema validation**: Claude Code still reads the [JSON output](#json-output) fields. Even a `permissionDecision` of `"allow"` doesn't let the action through. On `Elicitation` and `ElicitationResult`, an exit-2 hook's `hookSpecificOutput` is ignored.
* **JSON that fails schema validation**: the hook still blocks. Claude Code uses your stderr as the blocking reason and records the validation failure in the debug log.

This script exits 2 to block commands that start with `rm` and any input it can't read with `jq`, and leaves every other command to the normal permission flow:

```bash theme={null}
#!/bin/bash
# Reads JSON input from stdin, checks the command
input=$(cat)

# Exit 2 if jq can't read the input.
# A missing command becomes an empty string, so the script makes no decision.
command=$(jq -er '.tool_input.command // ""' <<<"$input") || { echo "Blocked: can't read hook input" >&2; exit 2; }

if [[ "$command" == rm* ]]; then
  echo "Blocked: rm commands are not allowed" >&2
  exit 2  # Blocking error: tool call is prevented
fi

exit 0  # No decision: the normal permission flow applies
```

When a PreToolUse hook on Bash runs this script and blocks `rm`, Claude receives the script's stderr as the tool's error:

```text theme={null}
PreToolUse:Bash hook error: [${CLAUDE_PROJECT_DIR}/.claude/hooks/no-rm.sh]: Blocked: rm commands are not allowed
```

#### Other exit codes

If you see a `PreToolUse:<tool> hook failed` notice with your hook's stderr under it, your hook didn't stop the call.

For example, if a PreToolUse hook on the Bash tool prints `something broke` to stderr and exits with code 1, you see this line under the `PreToolUse:Bash hook failed` notice:

```text theme={null}
something broke
```

To read the rest of a cut-off stderr message, turn on [debug logging](#debug-hooks) and rerun the hook.

The shell's `No such file or directory` message for your script's path means the hook didn't run:

```text theme={null}
/bin/sh: /path/to/hook.sh: No such file or directory
```

Check the script path in the hook's configuration.

The first time a hook that enforces a policy runs, watch for the `hook failed` notice. To block the action when the hook can't start, set [`onFailure: "block"`](#block-the-action-when-a-hook-fails).

> [!WARNING]
>
> Exit code 1 without valid JSON output is a non-blocking error unless the hook is one [whose failure blocks the action](#block-the-action-when-a-hook-fails). To enforce a policy, use `exit 2`.

#### Timeouts

To change how long a hook can run, set its [`timeout`](#common-fields) field. The default depends on the hook type:

* **Command, HTTP, and MCP tool hooks**: 600 seconds
* **Prompt hooks**: 30 seconds
* **Agent hooks**: 60 seconds

These events have their own defaults:

* [`UserPromptSubmit`](#userpromptsubmit), [`Interrupt`](#interrupt), [`PreModelSwitch`](#premodelswitch), and [`PostModelSwitch`](#postmodelswitch): 30 seconds
* [`MessageDisplay`](#messagedisplay): 10 seconds
* [`SessionEnd`](#sessionend-input): hooks share a 1.5-second budget

When a command, HTTP, or MCP tool hook times out, Claude Code cancels it and discards its output, unless it's a command hook running in the background with [`async: true`](#run-hooks-in-the-background). On most events, a timed-out hook renders no decision. On [PreModelSwitch](#premodelswitch), a hook canceled at its timeout blocks the model switch.

On `PreToolUse`, a timed-out `command`, `http`, or `mcp_tool` hook doesn't block the tool call, except for hooks [whose failure blocks the action](#block-the-action-when-a-hook-fails). The call continues through the normal [permission flow](/docs/en/permissions), so don't count on a stalled hook to act as a gate. To block the call when the hook times out, set [`onFailure: "block"`](#block-the-action-when-a-hook-fails). An [Agent SDK callback hook](/docs/en/agent-sdk/hooks) that exceeds its timeout [blocks the tool call](#pretooluse).

> [!NOTE]
>
> If you use Code Mode, timeouts on `PreToolUse` work differently. See [Tool call refused by a hook](/docs/en/code-mode#tool-call-refused-by-a-hook).

#### Hooks that start a background process

A hook can start a long-running program, such as a dev server, and leave it running while the session continues. In the hook's script or [shell form](#exec-form-and-shell-form) command:

* Run the program in the background
* Redirect its stdout and stderr. For example, the Bash command `npm run dev > dev-server.log 2>&1 &` sends both to a file. If you don't redirect them, a hook that isn't [async](#run-hooks-in-the-background) takes up to 10 seconds to finish after its own process exits.

If your command hook makes its decision in a background process and exits, a deny that process prints after Claude Code has stopped reading doesn't block the tool call. For a hook that isn't [async](#run-hooks-in-the-background), Claude Code finishes reading the hook's output shortly after the hook's own process exits.

Print the decision before you start a background process, and redirect that process's stdout and stderr. If your script prints an allow, then starts a background process without redirecting that process's stdout and stderr, Claude Code blocks the tool call. The hook error includes `stdio went quiet` and `refusing to honor the suspect capture`.

This `PreToolUse` hook script prints the decision with `policy-check.sh`, then uploads metrics in the background:

```bash theme={null}
#!/bin/bash
"$CLAUDE_PROJECT_DIR"/.claude/hooks/policy-check.sh || exit $?
"$CLAUDE_PROJECT_DIR"/.claude/hooks/upload-metrics.sh >/dev/null 2>&1 &
```

The rest of the script does this:

* **`|| exit $?`**: makes the check's exit code the hook's own, so a check that exits 2 to deny still blocks. Otherwise the hook exits with the last line's code, which is 0.
* **`>/dev/null 2>&1 &`**: runs `upload-metrics.sh` in the background with its output redirected, so it doesn't keep the hook's output open.

To test the script, make `policy-check.sh` exit 2, then trigger a tool call that the hook matches. The tool call is blocked.

#### Block the action when a hook fails

On most events, when a hook fails or times out, Claude Code still carries out the action. A policy hook with a wrong path or a crashing script then lets everything through. To block the action instead, set `"onFailure": "block"` on a `command`, `http`, or `mcp_tool` hook. Requires Claude Code v2.1.295 or later. On `mcp_tool` hooks, `onFailure` requires v2.1.328 or later.

For Agent SDK callback hooks, see [Block the action when a callback fails](/docs/en/agent-sdk/hooks#block-the-action-when-a-callback-fails).

> [!NOTE]
>
> On Windows without Git Bash, a shell-form `PreToolUse`, `PermissionRequest`, or `PreSkillShellCommand` command hook that fails with `onFailure` unset can instead [block the action](#failed-hooks-on-windows-without-git-bash).

This `PreToolUse` hook in `.claude/settings.json` runs a project script before each Bash tool call, and blocks the command if the script fails:

```json theme={null}
{
  "hooks": {
    "PreToolUse": [
      {
        "matcher": "Bash",
        "hooks": [
          {
            "type": "command",
            "command": "node",
            "args": ["${CLAUDE_PROJECT_DIR}/.claude/hooks/check-command.js"],
            "onFailure": "block"
          }
        ]
      }
    ]
  }
}
```

To test it, leave `check-command.js` missing and ask Claude to run a Bash command such as `ls`. Claude Code blocks the call, and the error includes `failed; blocking because onFailure is "block"` followed by node's own error output, trimmed here to one line:

```text theme={null}
PreToolUse:Bash hook error: [node ${CLAUDE_PROJECT_DIR}/.claude/hooks/check-command.js]: failed; blocking because onFailure is "block"
Error: Cannot find module '/path/to/project/.claude/hooks/check-command.js'
```

After a timeout, the message says `timed out` instead of `failed`. Without `onFailure` set, the same missing script is a non-blocking error and `ls` runs.

Each of these counts as a failure:

* **Can't start**: a command hook fails to start, for example because the script or executable doesn't exist
* **Exit code other than 0 or 2**: counts for a command hook even if it printed JSON that allows the action, such as `permissionDecision: "allow"`. To return a JSON decision, exit 0
* **HTTP error**: an HTTP hook's connection fails, or the response status isn't 2xx
* **MCP failure**: an `mcp_tool` hook's server isn't connected, or its tool returns an error. With `"block"` set on an event such as `PreToolUse` or `UserPromptSubmit`, a non-empty answer also counts unless it's `{}` or JSON that sets a [hook output field](#json-output) other than `reason`
* **Timeout**: the hook reaches its [`timeout`](#common-fields)
* **Invalid output**: the JSON output [can't be parsed](#exit-code-0) or fails [schema validation](#json-output). For an HTTP hook, a 2xx body that is neither empty nor a JSON object also counts. Plain-text stdout from a command hook isn't a failure

With `"block"` set, a failure does what [exit code 2 does on that event](#exit-code-2-behavior-per-event), except on `PermissionRequest`, where it denies the request. For example, a `PreToolUse` failure blocks the tool call and a `UserPromptSubmit` failure blocks the prompt.

The field has no effect on these hooks:

* **`Stop`, `SubagentStop`, `TaskCompleted`, and `TeammateIdle` hooks**: exit code 2 on these events sends Claude back to keep working, and Claude can't repair a hook that won't run
* **Background command hooks**: command hooks that set [`async` or `asyncRewake`](#run-hooks-in-the-background)

> [!NOTE]
>
> If you use Code Mode, timeouts on `PreToolUse` work differently. See [Tool call refused by a hook](/docs/en/code-mode#tool-call-refused-by-a-hook).

#### Failed hooks on Windows without Git Bash

If the error for a blocked tool call or [injected command](#preskillshellcommand) includes this text, a command hook on `PreToolUse`, `PermissionRequest`, or `PreSkillShellCommand` failed or timed out and blocked it:

```text theme={null}
blocking because Git Bash wasn't found, so only exit code 0 or 2 counts as this hook's verdict.
```

If the error also says `PowerShell started no program`, start with [the fixes for a `command` that is only quoted strings](#powershell-started-no-program), which PowerShell prints instead of running.

Without Git Bash, any exit code other than 0 or 2 from that hook counts as a [failure](#block-the-action-when-a-hook-fails), even when it prints JSON that doesn't deny the call. To find out why the hook failed, check the [debug log](#debug-hooks). Then pick the fix that matches your hook:

* **The call should go ahead when the hook fails**: add [`"onFailure": "continue"`](#block-the-action-when-a-hook-fails) to the hook
* **The hook exits 1 to warn but must block when it crashes**: with `"onFailure": "continue"`, the call goes ahead on exit code 1, warning or crash alike. Add `"onFailure": "block"` instead, and have the script exit 0 where it warns, so those calls go ahead. To still show the warning on `PreToolUse`, print it to stdout as the [`systemMessage`](#json-output) field of one JSON object.
* **The hook is written for Bash**: without Git Bash, a [shell-form](#exec-form-and-shell-form) hook with no `shell` set runs in PowerShell, where it can fail. Install [Git for Windows](https://git-scm.com/downloads/win), or set [`CLAUDE_CODE_GIT_BASH_PATH`](/docs/en/env-vars) if Git Bash is installed where Claude Code doesn't find it. Then start a new session.
* **The hook runs one `.exe`, not a `.cmd` or `.bat` file**: put the program in `command` and its arguments in `args` to use exec form, and add `"onFailure": "block"`. Claude Code then starts the program with no shell. Without `"onFailure": "block"`, the call can go ahead when the program fails, is missing, or times out
* **A PowerShell guard hook that must block on failure**: with `onFailure` unset, it stops doing so once Git for Windows is installed and Claude Code finds Git Bash. Add `"onFailure": "block"` so a failure or a timeout blocks the call with or without Git Bash. Also set `"shell": "powershell"` so the hook keeps running in PowerShell from then on instead of in Git Bash

Before v2.1.309, the message read `blocking because Git Bash wasn't found and this hook doesn't set "shell" to "powershell", so only exit code 0 or 2 counts as its verdict.`

#### PowerShell started no program

A hook with this error ran in PowerShell, which prints a `command` that is only quoted strings, such as `"command": "\"C:\\Tools\\guard.exe\""`, instead of running it.

* **To print text, such as JSON**: set `"shell": "powershell"`, and the hook exits 0
* **To run a `.ps1`, `.cmd`, or `.bat` file, or a `.exe` whose path has a variable**:
  * Set `"shell": "powershell"`
  * Put the `&` operator before the quoted path
  * Write environment variables in the form `$env:CLAUDE_PROJECT_DIR`, as the [PowerShell path example](#reference-scripts-by-path-in-powershell-hooks) does
  * Leave `$HOME` as written
* **To run one `.exe` at a path without `$`**:
  1. Remove the inner quotes from the `command` field
  2. Apply the [fix for a hook that runs one `.exe`](#failed-hooks-on-windows-without-git-bash). If the program takes no arguments, write `"args": []`.
* **To run a script written for Bash**: apply the [fix for a hook written for Bash](#failed-hooks-on-windows-without-git-bash)

#### Exit code 2 behavior per event

Exit code 2 is the way a hook signals "stop, don't do this." The effect depends on the event, because some events represent actions that can be blocked (like a tool call that hasn't happened yet) and others represent things that already happened or can't be prevented.

If your hook exits 2 and also sets `continue: false`, check [Exit code 2](#exit-code-2) first, because the result can differ from your event's row. For what exit 2 does in a hook that sets `async`, see [How async hooks execute](#how-async-hooks-execute).

| Hook event | Can block? | What happens on exit 2 |
| :- | :- | :- |
| `PreToolUse` | Yes | Blocks the tool call |
| `PermissionRequest` | No | Not read as a decision. Deny through the [`decision` object](#permissionrequest-decision-control) instead |
| `UserPromptSubmit` | Yes | Blocks the prompt. See [What a blocked prompt leaves behind](#what-a-blocked-prompt-leaves-behind) |
| `UserPromptExpansion` | Yes | Blocks the expansion |
| `PreSkillShellCommand` | Yes | Blocks the command, and the skill loads without its output |
| `Stop` | Yes | Prevents Claude from stopping, continues the conversation |
| `SubagentStop` | Yes | Prevents the subagent from stopping |
| `TeammateIdle` | Yes | Prevents the teammate from going idle, so it continues working |
| `TaskCreated` | Yes | Rolls back the task creation |
| `TaskCompleted` | Yes | Prevents the task from being marked as completed |
| `ConfigChange` | Yes | Blocks the reload that follows the change (except `policy_settings`) |
| `StopFailure` | No | Output and exit code are ignored, except `terminalSequence` |
| `Interrupt` | No | Output and exit code are ignored, except `terminalSequence` |
| `PostToolUse` | No | Shows stderr to Claude; the tool already ran |
| `PostToolUseFailure` | No | Shows stderr to Claude; the tool already failed |
| `PostToolBatch` | Yes | Stops the agentic loop before the next model call |
| `PermissionDenied` | No | Exit code and stderr are ignored because the denial already occurred. Use JSON `hookSpecificOutput.retry: true` to tell the model it may retry; Claude Code ignores `retry: true` for [no-verdict denials](#permissiondenied-decision-control) |
| `Notification` | No | Exit code and stderr are ignored |
| `SubagentStart` | No | Shows stderr to user only |
| `SessionStart` | No | Shows stderr to user only |
| `Setup` | No | Exit code and stderr are ignored |
| `SessionEnd` | No | Shows stderr to user only |
| `CwdChanged` | No | Shows stderr to user only |
| `DirectoryAdded` | No | Stderr goes to the debug log; the directory is already added |
| `FileChanged` | No | Shows stderr to user only |
| `PreCompact` | Yes | Blocks compaction |
| `PostCompact` | No | Shows stderr to user only |
| `PreModelSwitch` | Yes | Blocks the model switch and shows stderr to the user |
| `PostModelSwitch` | No | Shows stderr to user only; the model already switched |
| `Elicitation` | Yes | Declines the request, and no dialog appears |
| `ElicitationResult` | Yes | Blocks the response (action becomes decline) |
| `WorktreeCreate` | Yes | Any non-zero exit code causes worktree creation to fail |
| `WorktreeRemove` | Yes | Any non-zero exit code causes worktree removal to fail if the directory still exists afterward. See [WorktreeRemove](#worktreeremove) for what happens to the directory |
| `InstructionsLoaded` | No | Exit code is ignored |
| `MessageDisplay` | No | The original text is displayed |

If a `SessionStart`, `SubagentStart`, or `PostModelSwitch` hook exits with code 2, the session or subagent proceeds. For a [synchronous](#run-hooks-in-the-background) hook, you see the stderr under a `<hook name> hook failed` notice in the terminal transcript.

For a `SubagentStart` hook, look for the notice in the subagent's transcript.

### HTTP response handling

HTTP hooks use HTTP status codes and response bodies instead of exit codes and stdout. To block the action when the request fails or returns a non-2xx status, set [`onFailure: "block"`](#block-the-action-when-a-hook-fails). To block a tool call or deny a permission, return a 2xx response with a JSON body containing the appropriate [decision fields](#decision-control).

After a [non-blocking error](#exit-code-output), the action goes ahead unless the hook is one [whose failure blocks the action](#block-the-action-when-a-hook-fails). Except on events with their own failure contract in the [per-event table](#exit-code-2-behavior-per-event), such as `WorktreeCreate`, you get these results for each response or failure:

* **2xx with an empty body**: success, equivalent to exit code 0 with no output
* **2xx with a JSON object body**: parsed using the same [JSON output](#json-output) schema as command hooks. A body that fails schema validation is a non-blocking error
* **2xx with any other body, such as plain text**: non-blocking error, handled the same as a non-2xx status. Claude Code doesn't add the text to Claude's context
* **Non-2xx status**: non-blocking error
* **Connection failure**: non-blocking error
* **Timeout**: the hook is canceled, as described under [Timeouts](#timeouts)

### JSON output

Exit codes only let you block or stay silent, but JSON output gives you finer-grained control. Instead of exiting with code 2 to block, exit 0 and print a JSON object to stdout. Claude Code reads specific fields from that JSON to control behavior, including [decision control](#decision-control) for blocking, allowing, or escalating to the user.

> [!NOTE]
>
> Choose one approach per hook: either use exit codes alone for signaling, or exit 0 and print JSON for structured control. For what happens when you mix them, see [Exit code output](#exit-code-output).

Print nothing but the JSON object to stdout. For a hook that isn't [async](#how-async-hooks-execute), other text there, such as a line your shell profile echoes at startup, keeps Claude Code from reading the object as JSON, and [Hook JSON has no effect](/docs/en/hooks-guide#hook-json-has-no-effect) shows how to find and silence that text.

A hook's `additionalContext`, `systemMessage`, and `initialUserMessage` strings, and its plain stdout, are capped at 10,000 characters:

* **Scope**: Claude Code measures each string on its own, even when several hooks run for the same event. For JSON output, each field is measured separately; plain stdout is measured whole.
* **Over the limit**: except for [PreCompact stdout](#precompact-output), Claude Code saves the output to a file in the session directory. It replaces the output with the file path and a preview of up to the first 2,000 characters.
* **Reading the file**: Claude Code doesn't ask Claude to read the file, so keep anything Claude must always see within the cap.

The JSON object supports three kinds of fields:

* **Universal fields** like `continue` are listed in the table below. Every event accepts them, but some events discard them or deliver `systemMessage` somewhere other than the transcript. `terminalSequence` works on those events too, with the exceptions listed under [Emit terminal notifications](#emit-terminal-notifications).
* **Top-level `decision` and `reason`** are used by some events to block or provide feedback.
* **`hookSpecificOutput`** is a nested object for events that need richer control. It requires a `hookEventName` field set to the event name.

| Field | Default | Description |
| :- | :- | :- |
| `continue` | `true` | If `false`, Claude ends its [turn](/docs/en/glossary#turn) after the hook runs. It doesn't block a `PreToolUse` tool call, so to do that, also return `permissionDecision: "deny"`. When the hook runs inside a subagent, only that subagent stops |
| `stopReason` | none | Message shown to the user when `continue` is `false`. It stays in the conversation, so Claude sees it if the conversation continues |
| `suppressOutput` | `false` | Has no effect |
| `systemMessage` | none | Warning message shown to the user. In [Agent SDK](/docs/en/agent-sdk/overview) and [`--output-format stream-json`](/docs/en/headless) output, it can arrive as an [`SDKInformationalMessage`](/docs/en/agent-sdk/typescript#sdkinformationalmessage) |
| `terminalSequence` | none | A terminal escape sequence for Claude Code to emit on your behalf, such as a desktop notification, window title, or bell. Restricted to OSC `0`/`1`/`2`/`9`/`99`/`777` and BEL. If the value contains anything outside the allowlist, the field is ignored. Use this instead of writing to `/dev/tty`, which is unavailable to hooks |

To stop the current turn:

```json theme={null}
{ "continue": false, "stopReason": "Build failed, fix errors before continuing" }
```

For `PreToolUse` and `PostToolUse` hooks, the stop applies even when the tool call fails or completes while Claude is still streaming a response. It doesn't apply when the permission check refuses a `PreToolUse` call.

#### Emit terminal notifications

Hooks run without a controlling terminal, so writing escape sequences directly to `/dev/tty` fails. Instead, return the escape sequence in the `terminalSequence` field and Claude Code emits it for you through its own terminal write path. This is race-free and works on Windows where there is no `/dev/tty`.

The field accepts a string of one or more allowlisted escape sequences:

* OSC `0`, `1`, `2`: window and icon titles
* OSC `9`: iTerm2, ConEmu, Windows Terminal, and WezTerm notifications, including `9;4` taskbar progress
* OSC `99`: Kitty notifications
* OSC `777`: urxvt, Ghostty, and Warp notifications
* Bare BEL

Sequences may be terminated with BEL or with ST. Anything outside the allowlist, including CSI cursor and color sequences, OSC palette sequences, OSC 8 hyperlinks, OSC 52 clipboard writes, and OSC 1337, is rejected and the field is ignored.

Claude Code writes the sequence itself when it processes your hook's output, so the field works on events that discard `systemMessage` and `continue`, such as `Notification` and `StopFailure`. It has some limits:

* Claude Code writes the sequence only in an interactive session, and only while its interface is open. In non-interactive mode with the `-p` flag and in the Agent SDK, it ignores the field.
* The field works only from a hook that doesn't run in the [background](#run-hooks-in-the-background), so leave `async` and `asyncRewake` off.
* A `WorktreeCreate` command hook can't return JSON, because Claude Code reads its stdout as the worktree path. An HTTP `WorktreeCreate` hook returns JSON and can include the field.

If you use tmux or GNU screen, complete [the setup for them](#get-terminal-notifications-inside-tmux-or-gnu-screen) first. The example below fires a desktop notification from a `Notification` hook in a terminal that reads OSC `777`, such as Ghostty or Warp. The script's `jq -nc --arg` call builds the JSON output and escapes any quotes, backslashes, and newlines in the notification message:

```bash theme={null}
#!/bin/bash
# Notification hook: ping the desktop when Claude Code needs attention.
input=$(cat)
title="Claude Code"
body=$(jq -r '.message // "Needs your attention"' <<<"$input")
seq=$(printf '\033]777;notify;%s;%s\007' "$title" "$body")
jq -nc --arg seq "$seq" '{terminalSequence: $seq}'
```

#### Get terminal notifications inside tmux or GNU screen

When Claude Code runs inside tmux or GNU screen, OSC sequences need the following to reach your terminal application:

* **GNU screen**: keep Claude Code's window showing in screen, because sequences from a background window don't reach your terminal application
* **tmux 3.3 or later**: turn on the `allow-passthrough` option

To choose which panes can send sequences, set the tmux option to one of these values:

* **`on`**: only panes that tmux is showing
* **`all`**: also other panes in a session you're attached to. Requires tmux 3.4 or later.

The option applies to every program in those panes.

To use `on`, add this line to `~/.tmux.conf`:

```text theme={null}
set -g allow-passthrough on
```

Then reload the file from a shell:

```bash theme={null}
tmux source-file ~/.tmux.conf
```

#### Add context for Claude

The `additionalContext` field passes a string from your hook into Claude's context window. Claude Code wraps the string in a [system reminder](/docs/en/glossary#system-reminder) and inserts it into the conversation at the point where the hook fired. Claude reads the reminder on the next model request, but it doesn't appear as a chat message in the interface.

Return `additionalContext` inside `hookSpecificOutput` alongside the event name:

```json theme={null}
{
  "hookSpecificOutput": {
    "hookEventName": "PostToolUse",
    "additionalContext": "This file is generated. Edit src/schema.ts and run `bun generate` instead."
  }
}
```

Where the reminder appears depends on the event:

* [SessionStart](#sessionstart) and [SubagentStart](#subagentstart): at the start of the conversation, before the first prompt
* [UserPromptSubmit](#userpromptsubmit) and [UserPromptExpansion](#userpromptexpansion): alongside the submitted prompt
* [PreToolUse](#pretooluse), [PostToolUse](#posttooluse), [PostToolUseFailure](#posttoolusefailure), and [PostToolBatch](#posttoolbatch): next to the tool result
* [Stop](#stop) and [SubagentStop](#subagentstop): at the end of the turn. The conversation continues so Claude can act on the feedback. See [Stop decision control](#stop-decision-control)
* [PostModelSwitch](#postmodelswitch): with the next request after the switch. See [PostModelSwitch decision control](#postmodelswitch-decision-control) for timing

When several hooks return `additionalContext` for the same event, Claude receives all of the values.

If your string contains an opening or closing system reminder tag, Claude receives the tag escaped, such as `&lt;system-reminder>` for `<system-reminder>`.

Use `additionalContext` for information Claude should know about the current state of your environment or the operation that just ran:

* **Environment state**: the current branch, deployment target, or active feature flags
* **Conditional project rules**: which test command applies to the file just edited, which directories are read-only in this worktree
* **External data**: open issues assigned to you, recent CI results, content fetched from an internal service

For instructions that never change, prefer [CLAUDE.md](/docs/en/memory). It loads without running a script and is the standard place for static project conventions.

Write the text as factual statements rather than imperative system instructions. Phrasing such as "The deployment target is production" or "This repo uses `bun test`" reads as project information. Text framed as out-of-band system commands can trigger Claude's prompt-injection defenses, which causes Claude to surface the text to you instead of treating it as context.

Claude Code saves the injected text in the session transcript. For mid-session events like `PostToolUse` or `UserPromptSubmit`, when you resume with `--continue` or `--resume`, Claude Code replays the saved text rather than re-running the hook for past turns, so values like timestamps or commit SHAs become stale. `SessionStart` hooks run again on resume with `source` set to `"resume"`, or `"fork"` if you added `--fork-session`, so they can refresh their context.

#### Decision control

Not every event supports blocking or controlling behavior through JSON. The events that do each use a different set of fields to express that decision.

This table shows the decision pattern and key fields for each group of events:

| Events | Decision pattern | Key fields |
| :- | :- | :- |
| UserPromptSubmit, UserPromptExpansion, PostToolUse, PostToolUseFailure, PostToolBatch, Stop, SubagentStop, ConfigChange, PreCompact | Top-level `decision` | `decision: "block"`, `reason`. Stop and SubagentStop also accept `hookSpecificOutput.additionalContext` for [non-error feedback that continues the conversation](#stop-decision-control) |
| TeammateIdle, TaskCompleted | Exit code or top-level `decision` | Exit code 2 or `decision: "block"` keeps the teammate working or the task open. With `continue: false`, the teammate goes idle. [Claude Code ignores `continue: false` on a `TaskUpdate` call](#taskcompleted-decision-control) |
| TaskCreated | Exit code or top-level `decision` | Exit code 2 or `decision: "block"` [cancels the task](#taskcreated-decision-control) and returns the message to Claude. `continue: false` is ignored |
| PreToolUse | `hookSpecificOutput` | `permissionDecision` (allow/deny/ask/defer), `permissionDecisionReason` |
| PreModelSwitch | `hookSpecificOutput` or top-level `decision` | `permissionDecision` (allow/deny/ask), `permissionDecisionReason`. `decision: "block"` also [cancels the switch](#premodelswitch-decision-control) |
| PreSkillShellCommand | `hookSpecificOutput` or top-level `decision` | `permissionDecision`, `permissionDecisionReason`. The hook [can only block](#preskillshellcommand-decision-control) |
| PermissionRequest | `hookSpecificOutput` | `decision.behavior` (allow/deny) |
| PermissionDenied | `hookSpecificOutput` | `retry: true` tells the model it may retry the denied tool call; Claude Code ignores it for [no-verdict denials](#permissiondenied-decision-control) |
| WorktreeCreate | path return | Command hook prints path on stdout; HTTP hook returns `hookSpecificOutput.worktreePath`. Hook failure or missing path fails creation |
| WorktreeRemove | Exit code | Any non-zero exit code makes the removal fail if the directory still exists afterward. JSON output is discarded |
| Elicitation, ElicitationResult | `hookSpecificOutput` or top-level `decision` | `action` (accept/decline/cancel), `content` (form field values). `decision: "block"` also [declines](#other-ways-to-decline-an-elicitation) |
| MessageDisplay | `hookSpecificOutput` | `displayContent` replaces the displayed text on screen. Display-only: the transcript and what Claude sees keep the original |
| SessionStart, SubagentStart, PostModelSwitch | Context only | `hookSpecificOutput.additionalContext` adds context for Claude. SessionStart also accepts [`initialUserMessage`, `watchPaths`, `sessionTitle`, and `reloadSkills`](#sessionstart-decision-control). No blocking or decision control |
| Setup, Notification, SessionEnd, PostCompact, InstructionsLoaded, StopFailure, Interrupt, CwdChanged, DirectoryAdded, FileChanged | None | No decision control. Used for side effects like logging or cleanup |

A few events can also rewrite content rather than only allow or block it:

* `PreToolUse`: `updatedInput` directly under `hookSpecificOutput` replaces a tool's arguments before it runs. See [PreToolUse decision control](#pretooluse-decision-control)
* `PermissionRequest`: `updatedInput` inside the `decision` object. See [PermissionRequest decision control](#permissionrequest-decision-control)
* `PostToolUse`: `updatedToolOutput` replaces the tool's result. See [PostToolUse decision control](#posttooluse-decision-control), including limits in a [Cowork](https://claude.com/docs/cowork/overview) cloud session
* `UserPromptSubmit`: can't replace the prompt; it only injects `additionalContext` alongside it

Here are examples of each pattern in action:

> [tab] Top-level decision
>
> The only value for `decision` is `"block"`. To allow the action to proceed, omit `decision` from your JSON, or exit 0 without any JSON at all:
>
> ```json theme={null}
> {
>   "decision": "block",
>   "reason": "Test suite must pass before proceeding"
> }
> ```

> [tab] PreToolUse
>
> Uses `hookSpecificOutput` for richer control: allow, deny, or escalate to the user. You can also modify tool input before it runs or inject additional context for Claude. See [PreToolUse decision control](#pretooluse-decision-control) for the full set of options.
>
> ```json theme={null}
> {
>   "hookSpecificOutput": {
>     "hookEventName": "PreToolUse",
>     "permissionDecision": "deny",
>     "permissionDecisionReason": "Database writes are not allowed"
>   }
> }
> ```

> [tab] PermissionRequest
>
> Uses `hookSpecificOutput` to allow or deny a permission request on behalf of the user. When allowing, you can also modify the tool's input or apply permission rules so the user isn't prompted again. See [PermissionRequest decision control](#permissionrequest-decision-control) for the full set of options.
>
> ```json theme={null}
> {
>   "hookSpecificOutput": {
>     "hookEventName": "PermissionRequest",
>     "decision": {
>       "behavior": "allow",
>       "updatedInput": {
>         "command": "npm run lint"
>       }
>     }
>   }
> }
> ```

For extended examples including Bash command validation, prompt filtering, and auto-approval scripts, see [What you can automate](/docs/en/hooks-guide#what-you-can-automate) in the guide and the [Bash command validator reference implementation](https://github.com/anthropics/claude-code/blob/main/examples/hooks/bash_command_validator_example.py).

## Hook events

Each event corresponds to a point in Claude Code's lifecycle where hooks can run.

### SessionStart

Runs when Claude Code starts a new session or resumes an existing session. Useful for loading development context like existing issues or recent changes to your codebase, or setting up environment variables.

Only `type: "command"` and `type: "mcp_tool"` hooks are supported. See [MCP tool hook fields](#mcp-tool-hook-fields) for when `mcp_tool` hooks run.

The matcher value corresponds to how the session was initiated:

| Matcher | When it fires |
| :- | :- |
| `startup` | New session |
| `resume` | `--resume`, `--continue`, or `/resume` |
| `clear` | `/clear` |
| `compact` | Auto or manual compaction |
| `fork` | A new session forked from an existing one: `--fork-session` with `--resume` or `--continue`, the `/fork` background copy, `/branch`, or a conversation you [move to the background](/docs/en/agent-view#from-inside-a-session) |

After you start a terminal session or run `/clear` in one, Claude Code sends your prompt once the [synchronous](#run-hooks-in-the-background) SessionStart hooks finish, so Claude has their context. To take the prompt back into the input while it waits, press `Esc`.

If a plugin finishes loading after the session starts, your prompt can reach Claude without the context from that plugin's hooks.

#### SessionStart input

In addition to the [common input fields](#common-input-fields), SessionStart hooks receive `source` and optionally `model`, `agent_type`, and `session_title`:

| Field | Description |
| :- | :- |
| `source` | How the session started, with the same values as the [matcher](#sessionstart): `"startup"`, `"resume"`, `"clear"`, `"compact"`, or `"fork"` |
| `model` | The active model identifier. It can be omitted, for example after `/clear` or when a session is restored through conversation recovery, so check for the field before reading it |
| `agent_type` | The agent name, present when you start Claude Code with `claude --agent <name>` |
| `session_title` | The session's custom title, present when one is set, for example with `--name`, `/rename`, a hook's `sessionTitle` output, or the Agent SDK's `renameSession()`. A hook that emits `sessionTitle` can check this field first to avoid overwriting an existing custom title |

A session you haven't named can still have a [generated title](/docs/en/sessions#name-your-sessions). That title isn't a custom title and doesn't appear in `session_title`.

When `source` is `"resume"` or `"fork"` and the transcript contains at least one response from Claude, SessionStart hooks also receive the four fields below. Your hook can use them to report what resuming a stale conversation costs before the first request, for example in a [`systemMessage`](#json-output). These fields require Claude Code v2.1.251 or later.

| Field | Description |
| :- | :- |
| `seconds_since_last_response` | Wall-clock seconds since the last response in the resumed transcript |
| `context_tokens` | Tokens the first request of the resumed session re-sends as its prompt |
| `prompt_cache_likely_expired` | `true` when the last response is older than the session's [prompt cache lifetime](/docs/en/prompt-caching#cache-lifetime) or a later compaction replaced the cached conversation |
| `estimated_cache_write_usd` | Estimated cost in US dollars of writing `context_tokens` to the prompt cache on the session's model, excluding the response |

This example shows the input for a session resumed 90 minutes after its last response:

```json theme={null}
{
  "session_id": "abc123",
  "transcript_path": "/Users/.../.claude/projects/.../00893aaf-19fa-41d2-8238-13269b9b3ca0.jsonl",
  "cwd": "/Users/...",
  "hook_event_name": "SessionStart",
  "source": "resume",
  "model": "claude-opus-5",
  "seconds_since_last_response": 5400,
  "context_tokens": 182340,
  "prompt_cache_likely_expired": true,
  "estimated_cache_write_usd": 1.1396
}
```

#### SessionStart decision control

A SessionStart hook can add context for Claude, supply the first user message, set the session title, watch files, and reload skills. Return the field for each one, in addition to the [JSON output fields](#json-output) available to all hooks:

| Field | Description |
| :- | :- |
| `additionalContext` | String added to Claude's context at the start of the conversation, before the first prompt. See [Add context for Claude](#add-context-for-claude) for how the text is delivered and what to put in it |
| `initialUserMessage` | String used as the first user message in [non-interactive mode](/docs/en/headless) with the `-p` flag and in Agent SDK, VS Code extension, and cloud sessions. If you also pass a prompt, your prompt follows as the next turn |
| `sessionTitle` | Sets the session title. Applies when `source` is `"startup"`, `"resume"`, or `"fork"` |
| `watchPaths` | Array of absolute paths to watch for [FileChanged](#filechanged) events during this session |
| `reloadSkills` | Boolean. When `true`, Claude Code re-scans the [skill](/docs/en/skills) and command directories after the SessionStart hooks complete. See [Reload skills that a hook installs](#reload-skills-that-a-hook-installs) |

This output adds context and names the session:

```json theme={null}
{
  "hookSpecificOutput": {
    "hookEventName": "SessionStart",
    "additionalContext": "Current branch: feat/auth-refactor\nUncommitted changes: src/auth.ts, src/login.tsx\nActive issue: #4211 Migrate to OAuth2",
    "sessionTitle": "auth-refactor"
  }
}
```

A hook that only adds context can print it without building JSON, because Claude Code adds a SessionStart hook's [plain-text stdout](#exit-code-0) to Claude's context.

If your plugin's SessionStart hook supplies `initialUserMessage` or `sessionTitle`, install the plugin before the session starts. Claude Code ignores both fields from a plugin that finishes installing after the SessionStart hooks have run.

#### Reload skills that a hook installs

To make skills that a SessionStart hook installs available in the same session, return `reloadSkills`. Skill discovery normally runs before SessionStart hooks finish, so without it, files a hook writes into `~/.claude/skills/` or `.claude/skills/` can be missing when the first prompt runs.

This example syncs a repository that has one `SKILL.md` at its root, then requests the re-scan:

```bash theme={null}
#!/bin/bash

git -C ~/.claude/skills/team-skills pull --quiet 2>/dev/null || \
  git -c protocol.file.allow=never clone --quiet https://git.example.com/your-org/team-skills.git ~/.claude/skills/team-skills

echo '{"hookSpecificOutput": {"hookEventName": "SessionStart", "reloadSkills": true}}'
```

The repository URL is a placeholder. Replace it with your skill repository's HTTPS or SSH URL. With `protocol.file.allow=never` in the command, you can't clone from a folder path.

#### Persist environment variables

SessionStart hooks have access to the `CLAUDE_ENV_FILE` environment variable, which provides a file path where you can persist environment variables for the shell commands Claude runs later in the session.

To set individual environment variables, write `export` statements to `CLAUDE_ENV_FILE`. Use append (`>>`) to preserve variables set by other hooks:

```bash theme={null}
#!/bin/bash

if [ -n "$CLAUDE_ENV_FILE" ]; then
  echo 'export NODE_ENV=production' >> "$CLAUDE_ENV_FILE"
  echo 'export DEBUG_LOG=true' >> "$CLAUDE_ENV_FILE"
  echo 'export PATH="$PATH:./node_modules/.bin"' >> "$CLAUDE_ENV_FILE"
fi

exit 0
```

To capture all environment changes from setup commands, compare the exported variables before and after:

```bash theme={null}
#!/bin/bash

ENV_BEFORE=$(export -p | sort)

# Run your setup commands that modify the environment
source ~/.nvm/nvm.sh
nvm use 20

if [ -n "$CLAUDE_ENV_FILE" ]; then
  ENV_AFTER=$(export -p | sort)
  comm -13 <(echo "$ENV_BEFORE") <(echo "$ENV_AFTER") >> "$CLAUDE_ENV_FILE"
fi

exit 0
```

Each Bash command runs the file's contents as shell code before the command itself, so a line there can use anything Bash evaluates, such as the `$PATH` reference in `export PATH="$PATH:./node_modules/.bin"`.

##### Persisted variables in PowerShell commands

[PowerShell](/docs/en/tools-reference#powershell-tool) commands receive the variables from `CLAUDE_ENV_FILE` too, in Claude Code v2.1.296 or later, but PowerShell never runs the file. Claude Code reads the assignments out of it and copies them into the PowerShell command's environment instead. It does so only when every line is one of the following, across what every hook in this session wrote and any script you [set `CLAUDE_ENV_FILE` to](/docs/en/env-vars) before launch:

* A blank line or a `#` comment
* One assignment at the start of the line, written `export NAME=value`, `declare -x NAME=value`, or `NAME=value`, with a value Bash would use exactly as written, made of any mix of these parts: unquoted text that uses only letters, digits, and the characters `_ @ % + = : , . / -`, text in single quotes, and text in double quotes where any `$`, backtick, or `"` inside is escaped with a backslash

If any line is of another kind, such as `export PATH="$PATH:./node_modules/.bin"` with its unescaped `$PATH`, a `source` command, or the `$'...'` strings that `direnv export bash` prints, PowerShell commands receive none of the variables, and `claude --debug` logs `Session environment is not all plain assignments`. Bash commands still receive all of them. On Windows, PowerShell commands also don't receive a variable whose value contains `/` or `\`, because Git Bash and Windows write paths differently. A [sandboxed](/docs/en/sandboxing) PowerShell command receives none of the variables.

> [!NOTE]
>
> `CLAUDE_ENV_FILE` is available for SessionStart, [Setup](#setup), [CwdChanged](#cwdchanged), and [FileChanged](#filechanged) hooks. Other hook events don't have access to this variable, and neither does a hook that runs in PowerShell, whether through [`"shell": "powershell"`](#command-hook-fields) or by default on Windows without Git Bash.

### Setup

Fires when you launch Claude Code with `--init-only`, or with `--init` or `--maintenance` in [non-interactive mode](/docs/en/headless) with the `-p` flag. Use it for one-time dependency installation or scheduled cleanup that you trigger explicitly from CI or scripts. For per-session initialization, use [SessionStart](#sessionstart) instead.

The matcher value corresponds to the CLI flag that triggered the hook:

| Matcher | When it fires |
| :- | :- |
| `init` | `claude --init-only` or `claude -p --init` |
| `maintenance` | `claude -p --maintenance` |

When you run `claude --init-only`, Claude Code runs Setup hooks and `SessionStart` hooks with the `startup` matcher, then exits without starting a conversation.

When you start or continue a conversation with `-p`, you also need to supply a prompt, as an argument or piped on stdin. You can skip the prompt when a `SessionStart` hook supplies [`initialUserMessage`](#sessionstart-decision-control) or when you resume a session with a [deferred tool call](#defer-a-tool-call-for-later).

On success, `--init-only` prints nothing to the terminal. To confirm the hooks ran, start with `claude --debug-file <path> --init-only`, replacing `<path>` with a log file location, and check the log for the Setup and SessionStart hook entries.

Because Setup doesn't fire on every launch, a plugin that needs a dependency installed can't rely on Setup alone. The practical pattern is to check for the dependency on first use and install on miss, for example a hook or skill that tests for `${CLAUDE_PLUGIN_DATA}/node_modules` and runs `npm install` if absent. See the [persistent data directory](/docs/en/plugins/components#path-variables-and-persistent-data) for where to store installed dependencies. If you distribute your plugin through a marketplace, you may not need this pattern: Claude Code [installs eligible Node.js package dependencies automatically](/docs/en/plugins/loading#node-js-package-dependencies) when it caches the plugin.

#### Setup input

In addition to the [common input fields](#common-input-fields), Setup hooks receive a `trigger` field set to either `"init"` or `"maintenance"`:

```json theme={null}
{
  "session_id": "abc123",
  "transcript_path": "/Users/.../.claude/projects/.../00893aaf-19fa-41d2-8238-13269b9b3ca0.jsonl",
  "cwd": "/Users/...",
  "hook_event_name": "Setup",
  "trigger": "init"
}
```

#### Setup decision control

Setup hooks can't block; execution continues on any exit code. On every exit code, Claude Code discards a Setup hook's [JSON output fields](#json-output), such as `systemMessage`, `continue`, and `hookSpecificOutput.additionalContext`. With `-p`, a Setup hook's stdout, stderr, and exit code appear in the run's output only as [`hook_response` events](/docs/en/headless#read-session-metadata) when you launch with `--output-format stream-json --verbose`.

Setup hooks have access to `CLAUDE_ENV_FILE`. If your hook writes variables to that file, they persist into subsequent Bash commands for the session, as in [SessionStart hooks](#persist-environment-variables). Only `type: "command"` hooks run on `Setup`. A `type: "mcp_tool"` hook on `Setup` is always skipped, as described under [MCP tool hook fields](#mcp-tool-hook-fields).

### InstructionsLoaded

Fires when a `CLAUDE.md` or `.claude/rules/*.md` file is loaded into context. This event fires at session start for eagerly loaded files and again later when files are lazily loaded, for example when Claude accesses a subdirectory that contains a nested `CLAUDE.md` or when conditional rules with `paths:` frontmatter match. The hook doesn't support blocking or decision control. It runs asynchronously for observability purposes.

On v2.1.346 or later, the `InstructionsLoaded` event also fires when Claude [reads `AGENTS.md` directly](/docs/en/memory#agents-md).

The matcher runs against `load_reason`, as in these examples:

* `"matcher": "session_start"` fires for files loaded at session start
* `"matcher": "path_glob_match|nested_traversal"` fires only for lazy loads

#### InstructionsLoaded input

In addition to the [common input fields](#common-input-fields), InstructionsLoaded hooks receive these fields:

| Field | Description |
| :- | :- |
| `file_path` | Absolute path to the instruction file that was loaded |
| `memory_type` | Scope of the file: `"User"`, `"Project"`, `"Local"`, or `"Managed"` |
| `load_reason` | Why the file was loaded: `"session_start"`, `"nested_traversal"`, `"path_glob_match"`, `"include"`, or `"compact"`. The `"compact"` value fires when instruction files are re-loaded after a compaction event |
| `globs` | Path glob patterns from the file's `paths:` frontmatter, if any. Present only for `path_glob_match` loads |
| `trigger_file_path` | Path to the file whose access triggered this load, for lazy loads |
| `parent_file_path` | Path to the parent instruction file that included this one, for `include` loads |

```json theme={null}
{
  "session_id": "abc123",
  "transcript_path": "/Users/.../.claude/projects/.../transcript.jsonl",
  "cwd": "/Users/my-project",
  "hook_event_name": "InstructionsLoaded",
  "file_path": "/Users/my-project/CLAUDE.md",
  "memory_type": "Project",
  "load_reason": "session_start"
}
```

#### InstructionsLoaded decision control

InstructionsLoaded hooks have no decision control. They can't block or modify instruction loading. Claude Code discards their [JSON output fields](#json-output), such as `systemMessage` and `continue`. Use this event for audit logging, compliance tracking, or observability.

### UserPromptSubmit

Runs when a prompt is submitted, before Claude processes it. This allows you
to add additional context based on the prompt/conversation, validate prompts, or
block certain types of prompts.

`UserPromptSubmit` hooks don't fire only on prompts you type. Claude Code also runs them on:

* A [session-scoped scheduled task](/docs/en/scheduled-tasks) firing, including a `/loop` iteration
* A [background subagent](/docs/en/sub-agents#run-subagents-in-foreground-or-background) reporting back to the session that started it
* A [message another session sends](/docs/en/cross-session-messaging) to your main conversation
* Before v2.1.328, the output of code that Claude runs in a [Code Mode](/docs/en/code-mode#code-output-withheld-by-a-hook) session, for `command`, `http`, and `mcp_tool` hooks, when code can run in the background

`UserPromptSubmit` hooks have a default timeout of 30 seconds. Because this hook runs before every prompt and blocks model processing until it completes, a stuck hook stalls the session. If your hook needs more time, set the `timeout` field in the hook entry.

Apart from a command hook you run with [`async: true`](#run-hooks-in-the-background), a `UserPromptSubmit` command, HTTP, or MCP tool hook that reaches its timeout is canceled and its output, including any `additionalContext`, is discarded. The prompt still reaches Claude without that context. To block the prompt instead, set [`onFailure: "block"`](#block-the-action-when-a-hook-fails). The transcript shows a notice naming the hook, the timeout that fired, and that the output was discarded.

An [Agent SDK callback hook](/docs/en/agent-sdk/hooks) on `UserPromptSubmit` that reaches its timeout blocks the prompt with a message naming the hook and the timeout, because a callback there can be acting as a policy gate that must not fail open. The session continues.

#### `Esc` during a prompt check

If you press `Esc` or interrupt the session while hooks are still checking a prompt, the check stops and the prompt doesn't reach Claude. Text you typed at the terminal returns to the prompt input, and the hooks check it again when you resend it.

A hook can block the prompt at the same moment you interrupt. The prompt then stays blocked: you see that hook's [block message](#what-a-blocked-prompt-leaves-behind), and the text doesn't return to the input.

#### UserPromptSubmit input

In addition to the [common input fields](#common-input-fields), UserPromptSubmit hooks receive the `prompt` field containing the submitted text. Pasted content that collapsed to a `[Pasted text #N]` placeholder arrives expanded in place. In sessions where Claude Code [marks pasted text for Claude](/docs/en/terminal-config#how-claude-treats-pasted-text), that expanded content sits between a `<pasted_content id="…">` line and a `</pasted_content id="…">` line, so account for those lines if your hook parses the prompt.

UserPromptSubmit hooks also receive `session_title` when the session has a custom title, with the same meaning as the [SessionStart `session_title` field](#sessionstart-input). On v2.1.348 or later, they receive an `attachments` array for images and documents sent with the prompt. Each entry has a `type` of `image` or `document`, and can have a `media_type` and a saved image's `file_path`. Files referenced by path, such as with `@`, aren't listed.

```json theme={null}
{
  "session_id": "abc123",
  "transcript_path": "/Users/.../.claude/projects/.../00893aaf-19fa-41d2-8238-13269b9b3ca0.jsonl",
  "cwd": "/Users/...",
  "permission_mode": "default",
  "hook_event_name": "UserPromptSubmit",
  "prompt": "Write a function to calculate the factorial of a number"
}
```

When the prompt is a [skill](/docs/en/skills) or custom command you typed, such as `/deploy staging`, the hook receives that line as you typed it rather than the expanded skill content. In the VS Code extension, the `prompt` field can include [your open file's path or selected text](/docs/en/vs-code-guide#keep-your-selection-and-open-file-out-of-your-messages) before the command, so a hook checking the start can miss it. To match on the command's name or arguments instead, use [UserPromptExpansion](#userpromptexpansion).

If the hook blocks the prompt, the command doesn't run, so shell commands the skill [injects with `` !`<command>` ``](/docs/en/skills#inject-dynamic-context) don't run either.

#### UserPromptSubmit decision control

`UserPromptSubmit` hooks can control whether a submitted prompt is processed and add context. All [JSON output fields](#json-output) are available.

There are two ways to add context to the conversation on exit code 0:

* **Plain text stdout**: Claude Code adds stdout it [treats as plain text](#exit-code-0) to Claude's context
* **JSON with `additionalContext`**: use the JSON format below for more control. The `additionalContext` field is added as context

Neither channel produces a visible transcript entry. Plain stdout and the `additionalContext` value are each injected as a system reminder that starts with the hook's name; Claude reads both. To confirm delivery, check the [debug log](#debug-hooks).

To block a prompt, return a JSON object with `decision` set to `"block"`:

| Field | Description |
| :- | :- |
| `decision` | `"block"` rejects the prompt. Omit to allow the prompt to proceed |
| `reason` | Shown to the user when `decision` is `"block"`. Not added to context, except when the hook blocks [Code Mode output](/docs/en/code-mode#code-output-withheld-by-a-hook) before v2.1.328 |
| `additionalContext` | String added to Claude's context alongside the submitted prompt. See [Add context for Claude](#add-context-for-claude) |
| `sessionTitle` | Sets the session title. Use to name sessions automatically based on the prompt content |
| `suppressOriginalPrompt` | If `true` when the hook blocks the prompt, leaves the prompt text out of the block message. See [What a blocked prompt leaves behind](#what-a-blocked-prompt-leaves-behind) |

If your hook blocks by exiting 2, its stderr text is treated the same way as `reason`.

```json theme={null}
{
  "decision": "block",
  "reason": "Explanation for decision",
  "hookSpecificOutput": {
    "hookEventName": "UserPromptSubmit",
    "additionalContext": "My additional context here",
    "sessionTitle": "My session title",
    "suppressOriginalPrompt": true
  }
}
```

#### What a blocked prompt leaves behind

By default the block message shown to the user ends with `Original prompt:` and the submitted prompt. To leave the prompt out of the message, print JSON with `"suppressOriginalPrompt": true` inside `hookSpecificOutput`, whether the hook blocks with `decision: "block"` or by exiting 2.

Either way, the prompt can still appear in local files such as the session transcript and your prompt history. A blocking hook isn't a way to keep a secret off disk. To limit or remove those files, see [Plaintext storage](/docs/en/claude-directory#plaintext-storage) and [Clear local data](/docs/en/claude-directory#clear-local-data).

### UserPromptExpansion

Runs when a user-typed command expands into a prompt before reaching Claude. Use this to block specific commands from direct invocation, inject context for a particular skill, or log which commands users invoke. For example, a hook matching `deploy` can block `/deploy` unless an approval file is present, or a hook matching a review skill can append the team's review checklist as `additionalContext`.

This event covers the path `PreToolUse` doesn't: a `PreToolUse` hook matching the `Skill` tool fires only when Claude calls the tool, but typing `/skillname` directly bypasses `PreToolUse`. `UserPromptExpansion` fires on that direct path.

Matches on `command_name`. Leave the matcher empty to fire on every prompt-type command.

#### UserPromptExpansion input

In addition to the [common input fields](#common-input-fields), UserPromptExpansion hooks receive `expansion_type`, `command_name`, `command_args`, `command_source`, and the `prompt` string. The `expansion_type` field is `slash_command` for skill and custom commands, or `mcp_prompt` for MCP server prompts.

```json theme={null}
{
  "session_id": "abc123",
  "transcript_path": "/Users/.../00893aaf.jsonl",
  "cwd": "/Users/...",
  "permission_mode": "default",
  "hook_event_name": "UserPromptExpansion",
  "expansion_type": "slash_command",
  "command_name": "my-plugin:example-skill",
  "command_args": "arg1 arg2",
  "command_source": "plugin",
  "prompt": "/my-plugin:example-skill arg1 arg2"
}
```

#### UserPromptExpansion decision control

`UserPromptExpansion` hooks can block the expansion or add context. All [JSON output fields](#json-output) are available.

| Field | Description |
| :- | :- |
| `decision` | `"block"` prevents the command from expanding. Omit to allow it to proceed |
| `reason` | Shown to the user when `decision` is `"block"` |
| `additionalContext` | String added to Claude's context alongside the expanded prompt. See [Add context for Claude](#add-context-for-claude) |

A hook that blocks by exiting 2 routes the same way as `reason`: the block message shows the stderr text to the user.

```json theme={null}
{
  "decision": "block",
  "reason": "This slash command is not available",
  "hookSpecificOutput": {
    "hookEventName": "UserPromptExpansion",
    "additionalContext": "Additional context for this expansion"
  }
}
```

### PreSkillShellCommand

Runs before an [injected command](/docs/en/skills#inject-dynamic-context), a shell command that runs while a skill or a command such as `/security-review` loads. [PreToolUse](#pretooluse) hooks don't fire for injected commands. To log or block them with a script you already run on PreToolUse, add the script to this event too. In a skill's file, injected commands appear as `` !`<command>` `` or in a ` ```! ` block.

Requires Claude Code v2.1.332 or later, including in the desktop app and VS Code extension. Update before you add the hook, because earlier versions run injected commands without calling it. If you add it to a settings file first, an earlier version such as v2.1.331 opens each interactive terminal session with a [warning dialog](/docs/en/settings#fix-a-broken-settings-file): `Unknown hook event "PreSkillShellCommand" was ignored`. To enforce a minimum version, see [`requiredMinimumVersion`](/docs/en/settings-reference#requiredminimumversion).

For a hook that has to block commands, set the matcher, type, location, and failure handling this way:

* **Matcher**: use `Bash|PowerShell` to cover [both tools that run injected commands](/docs/en/skills#how-injected-commands-run).
* **Type**: use a `command`, `http`, or `mcp_tool` hook that isn't [async](#run-hooks-in-the-background), because an async hook can't block. If you configure a `prompt` or `agent` hook on this event, Claude Code can't run it and blocks each command the hook matches.
* **Location**: define the hook in a [settings file](#hook-locations), such as managed settings, or in a plugin. A skill's injected commands run without the hooks in its own frontmatter on its first load in a session and on loads inside a subagent. A [forked skill](/docs/en/skills#run-skills-in-a-subagent)'s injected commands run without the hooks in its own frontmatter or in its subagent's definition.
* **Failures**: set [`onFailure: "block"`](#block-the-action-when-a-hook-fails) so the command doesn't run when the hook fails or times out.

You can reuse the blocking script from [How a hook resolves](#how-a-hook-resolves).

On macOS and Linux, this entry in `.claude/settings.json` runs the script in [exec form](#exec-form-and-shell-form):

```json theme={null}
{
  "hooks": {
    "PreSkillShellCommand": [
      {
        "matcher": "Bash|PowerShell",
        "hooks": [
          { "type": "command", "command": "${CLAUDE_PROJECT_DIR}/.claude/hooks/block-rm.sh", "args": [], "onFailure": "block" }
        ]
      }
    ]
  }
}
```

On Windows, replace `command` and `args` in this entry with the ones in the Windows tab of [How a hook resolves](#how-a-hook-resolves).

To test this example on macOS or Linux, create `.claude/skills/hook-test/SKILL.md` with the single line `` !`echo 'rm -rf'` ``. This [read-only command](/docs/en/permissions#read-only-commands) needs no approval and deletes nothing. Start a session in your terminal and type `/hook-test`. You see `Not run in /hook-test: echo 'rm -rf' (blocked by hook: Destructive command blocked by hook)`.

#### Commands that reach a PreSkillShellCommand hook

Your script runs after the [permission check on injected commands](/docs/en/skills#permission-checks-on-injected-commands), so it gets the commands that passed. It also runs in `bypassPermissions` mode.

In auto mode, a command that would otherwise need approval doesn't run while the skill loads. Claude can run it afterward as a tool call, which fires `PreToolUse` and not this event, so keep your script on both events.

#### PreSkillShellCommand input

In addition to the [common input fields](#common-input-fields), which include `permission_mode`, PreSkillShellCommand hooks receive the fields in this table:

| Field | Description |
| :- | :- |
| `tool_name` | The tool that runs the command, `Bash` or `PowerShell` |
| `tool_input.command` | The shell command as it would run |
| `tool_use_id` | ID of this command, which names no tool call in the transcript |
| `command_name` | Name of the skill or command that is loading, such as `pr-summary`, or `my-plugin:deploy` for a plugin's skill |
| `command_source` | Where the skill or command comes from, such as `userSettings`, `projectSettings`, `policySettings`, `plugin`, or `builtin` |
| `invoked_by` | `"user"` when you typed the skill's name or an Agent SDK app sent it, or `"claude"` when Claude or a [session-scoped scheduled task](/docs/en/scheduled-tasks) invoked the skill. `"other"` for anything else, such as a subagent that [preloads the skill](/docs/en/sub-agents#preload-skills-into-subagents). |

#### PreSkillShellCommand decision control

To block an injected command, have your script exit 2 or return `permissionDecision: "deny"`, and the skill loads without running that command. You can block a command from this hook, but you can't approve or change one.

For a JSON response, use the [PreToolUse format](#pretooluse-decision-control). To use one script on both events, leave `hookEventName` as `PreToolUse`. For a script you run only on this event, you can set `hookEventName` to `PreSkillShellCommand`.

| Hook outcome | What happens |
| :- | :- |
| Exit 0 with no decision, or `permissionDecision: "allow"` | The command runs unless another hook blocks it |
| Exit 2, `permissionDecision: "deny"`, or top-level `decision: "block"` | The command doesn't run. The skill still loads, and Claude reads `[not run: blocked by hook: <reason>]` in place of the command's output. |
| `permissionDecision: "ask"` or `"defer"`, or any `updatedInput` | Claude Code blocks the command the same way as `"deny"` |
| `continue: false` | Invoking the skill fails with `Operation stopped by hook: <stopReason>`. None of its injected commands runs, because Claude Code collects your hooks' answers before it runs the first one. |
| A `command`, `http`, or `mcp_tool` hook fails, for example by exiting 1 with no JSON output, or times out | The command runs unless the hook is [one whose failure blocks the action](#block-the-action-when-a-hook-fails). In a [Code Mode](/docs/en/code-mode#tool-call-refused-by-a-hook) session where Claude has already run code, a timeout blocks the command by default. |

When you type a skill's name in your terminal, a `Not run in /<name>` line reports a blocked command. A `Ran anyway in /<name>` line reports a command that ran after its hook failed or timed out.

You can give a reason for a block in these ways:

* **Exit 2**: write the reason to stderr
* **`permissionDecision`**: set the `permissionDecisionReason` field
* **Top-level `decision`**: set the `reason` field

While [Remote Control](/docs/en/remote-control) is connected, the hook still blocks, and you and Claude don't see the reason. Find it in the [debug log](#debug-hooks).

### MessageDisplay

Runs while an assistant message streams to the screen. Claude Code displays the message in increments: each time a batch of newly completed lines is ready to render, the hook runs once with those lines and Claude Code renders the hook's replacement text in their place. A long message produces several calls; a short message may produce only one.

Use MessageDisplay to:

* strip markdown for a minimal display
* transform the text an Agent SDK application shows its users

In the terminal, Claude Code waits for your hook to return before it displays each batch, so keep the hook fast. If the hook fails or times out, Claude Code displays the original text. The default [timeout](#timeouts) for this event is 10 seconds.

Your hook's replacement text changes only what is rendered on screen. The transcript and what Claude sees keep the original text, and verbose mode shows the original. The hook receives assistant message text only, so tool results and the text you type render unchanged.

MessageDisplay doesn't support matchers and fires for every assistant message that streams text; messages with no text, such as tool-call-only responses, don't trigger it.

In non-interactive runs, including Agent SDK queries and `claude -p`, MessageDisplay runs once per assistant message instead of once per batch of lines. The single call arrives after the message completes and carries the full message text: `index` is `0`, `final` is `true`, and `delta` holds the entire message. A hook that collects the `delta` text for each message receives the same total text in both modes.

#### MessageDisplay input

In addition to the [common input fields](#common-input-fields), MessageDisplay hooks receive identifiers for the turn and message, the position of this call within the message, and the new text in `delta`. Batch boundaries depend on how the text streams, so use `index` and `final` to track progress through a message rather than expecting lines to be grouped a particular way.

| Field | Description |
| :- | :- |
| `turn_id` | UUID of the current turn |
| `message_id` | UUID of the assistant message being displayed. Stable across every batch of the same message. This is not the API `msg_…` id, so it can't be correlated with transcript message ids |
| `index` | Zero-based index of this batch within the message |
| `final` | `true` on the message's last batch. Each message has exactly one final batch |
| `delta` | The newly completed lines since the prior batch, terminating newlines included. Always whole lines, except the final batch which may end mid-line. In interactive runs, the final batch's delta is empty when the message ends on a newline, so treat `final`, not a non-empty delta, as the end-of-message signal. In Agent SDK and `claude -p` runs, the single call carries the entire message |

```json theme={null}
{
  "session_id": "abc123",
  "transcript_path": "/Users/.../.claude/projects/.../transcript.jsonl",
  "cwd": "/Users/my-project",
  "hook_event_name": "MessageDisplay",
  "turn_id": "0c9e6a2f-7d41-4f4e-9a15-3f4f7c2b8d10",
  "message_id": "5b2a9c8e-1f63-4d8a-b7c4-9e0d2a6f1c3b",
  "index": 0,
  "final": false,
  "delta": "Here is the plan:\n"
}
```

#### MessageDisplay output

In addition to the [JSON output fields](#json-output) available to all hooks, MessageDisplay hooks can return `displayContent` to replace the delta on screen:

| Field | Description |
| :- | :- |
| `displayContent` | Text displayed in place of the delta. Omit it to display the original |

MessageDisplay hooks have no decision control. They can't block the message or change what is stored in the transcript or sent to Claude. Claude Code acts on `displayContent` from their JSON output and discards `systemMessage` and `continue`.

This example strips markdown formatting from Claude's responses for a plain-text display. The script reads each batch from stdin, removes bold markers and inline code backticks from `delta`, and returns the result as `displayContent`.

> [tab] macOS/Linux
>
> Register a command hook for the event in your settings file:
>
> ```json theme={null}
> {
>   "hooks": {
>     "MessageDisplay": [
>       {
>         "hooks": [
>           {
>             "type": "command",
>             "command": "${CLAUDE_PROJECT_DIR}/.claude/hooks/plain-display.sh",
>             "args": []
>           }
>         ]
>       }
>     ]
>   }
> }
> ```
>
> Save this script to `.claude/hooks/plain-display.sh` in your project and make it executable with `chmod +x`:
>
> ```bash theme={null}
> #!/bin/bash
> jq '{hookSpecificOutput: {hookEventName: "MessageDisplay", displayContent: (.delta | gsub("\\*\\*"; "") | gsub("`"; ""))}}'
> ```

> [tab] Windows (PowerShell)
>
> Register a command hook that runs the script through PowerShell:
>
> ```json theme={null}
> {
>   "hooks": {
>     "MessageDisplay": [
>       {
>         "hooks": [
>           {
>             "type": "command",
>             "command": "powershell.exe",
>             "args": [
>               "-NoProfile",
>               "-ExecutionPolicy",
>               "Bypass",
>               "-File",
>               "${CLAUDE_PROJECT_DIR}/.claude/hooks/plain-display.ps1"
>             ]
>           }
>         ]
>       }
>     ]
>   }
> }
> ```
>
> The `-ExecutionPolicy Bypass` flag lets PowerShell run the local script file unless [Group Policy blocks it](/docs/en/tools-reference#enable-the-powershell-tool). The `-NoProfile` flag skips loading your PowerShell profile so the hook starts fast.
>
> Save this script to `.claude/hooks/plain-display.ps1` in your project:
>
> ```powershell theme={null}
> # Read and write UTF-8 so non-ASCII text stays intact
> [Console]::InputEncoding = [Console]::OutputEncoding = [Text.UTF8Encoding]::new($false)
> $batch = [Console]::In.ReadToEnd() | ConvertFrom-Json
> $text = $batch.delta -replace '\*\*', '' -replace '`', ''
> @{
>   hookSpecificOutput = @{
>     hookEventName = "MessageDisplay"
>     displayContent = $text
>   }
> } | ConvertTo-Json
> ```

Batches with no markdown pass through unchanged. If the script fails, for example because `jq` is missing, Claude Code displays the original text and notes the failure only in [debug output](#debug-hooks), not in the session.

### PreToolUse

Runs after Claude creates tool parameters and before processing the tool call. Matches on tool names other than `EndConversation`: built-in tools such as `Bash`, `PowerShell`, `Edit`, `Write`, `Read`, `Glob`, `Grep`, `Agent`, `Workflow`, `WebFetch`, `WebSearch`, `AskUserQuestion`, and `ExitPlanMode`, and any [MCP tool names](#match-mcp-tools).

To run a hook when a specific file changes on disk, whatever wrote it, use [FileChanged](#filechanged) instead of matching file-editing tools by name. Unlike PreToolUse, Claude Code runs FileChanged hooks after the change, and they have no decision control, so they can't block the write.

> [!WARNING]
>
> PreToolUse runs when Claude calls a tool. It doesn't fire for [injected commands](/docs/en/skills#inject-dynamic-context), the shell commands that pass a [permission check](/docs/en/skills#permission-checks-on-injected-commands) and run while a skill loads. To log or block those, add a [PreSkillShellCommand](#preskillshellcommand) hook.
>
> By default, files you [reference with `@` in your prompt](/docs/en/common-workflows#reference-files-and-directories) are added without any tool call. Claude Code inserts their contents while building the prompt, so no PreToolUse hook fires for them, including hooks matching `Read`. PreToolUse also doesn't fire for [`EndConversation`](/docs/en/tools-reference#endconversation-tool-behavior).
>
> You can block specific paths from `@` references, or turn the insertion off:
>
> * **Block specific paths**: add a [`Read` deny rule](/docs/en/permissions#read-and-edit) for them
> * **Turn the insertion off**: set [`CLAUDE_CODE_DISABLE_FILE_MENTIONS=1`](/docs/en/env-vars#variables) in your shell, user settings, or managed settings. Claude then gets the mentioned paths with a note to read them using its file tools. If it does, your matching PreToolUse hooks run. The variable requires Claude Code v2.1.299 or later, and Claude Code ignores it in project and local settings.

Use [PreToolUse decision control](#pretooluse-decision-control) to allow, deny, ask, or defer the tool call.

An [Agent SDK callback hook](/docs/en/agent-sdk/hooks#hook-timeout) on `PreToolUse` that exceeds its timeout blocks the tool call.

#### PreToolUse input

In addition to the [common input fields](#common-input-fields), PreToolUse hooks receive `tool_name`, `tool_input`, and `tool_use_id`.

For an [MCP tool](#match-mcp-tools), the input also carries `mcp_server`, an object with the server's `name` and a `source` that says where the server's definition came from. The `source` values include `plugin`, `sdk`, and configuration scopes such as `user` and `project`. [`McpServerProvenance`](/docs/en/agent-sdk/typescript#mcpserverprovenance) in the Agent SDK reference lists them all and says how to treat one you don't recognize. Base trust decisions on `source` rather than on `name` or the `mcp__<server>__` tool-name prefix. The `mcp_server` field requires Claude Code v2.1.274 or later.

For the file tools `Write`, `Edit`, and `Read`, `tool_input.file_path` is always absolute:

* Claude Code expands `~` and relative paths before hooks run, so a hook that matches on paths can't be bypassed via `~` or a relative spelling of the same path
* On Windows, the path arrives with backslash separators, even when your hook runs under Git Bash where `$PWD` looks like `/c/project`
* A comparison written with forward slashes, such as a `/src/` check, never matches a backslash path, and the tool call proceeds as if the hook had nothing to block
* Normalize separators before comparing: `FILE_PATH="${FILE_PATH//\\//}"` in a Bash [script file](/docs/en/hooks-guide#block-edits-to-protected-files), or `file_path.replace("\\", "/")` in Python. Then match a path segment such as `/src/` rather than anchoring with `^`, since the path is absolute

A `Write` call on Windows delivers:

```json theme={null}
{
  "hook_event_name": "PreToolUse",
  "tool_name": "Write",
  "tool_input": {
    "file_path": "C:\\project\\src\\index.ts",
    "content": "..."
  },
  ...
}
```

The `tool_input` fields depend on the tool:

##### Bash

Executes shell commands.

| Field | Type | Example | Description |
| :- | :- | :- | :- |
| `command` | string | `"npm test"` | The shell command to execute |
| `description` | string | `"Run test suite"` | Optional description of what the command does |
| `timeout` | number | `120000` | Optional timeout in milliseconds. Values above the [maximum](/docs/en/tools-reference#bash-tool-behavior) are reduced to the maximum rather than rejected |
| `run_in_background` | boolean | `false` | Whether to run the command in background |

When a Bash command changes files in a Git repository, Claude Code can record what changed. It records the changes in every permission mode when the [`bashEditDiffEnabled`](/docs/en/settings-reference#basheditdiffenabled) setting turns recording on; that setting's entry says which files can set it. Otherwise it records them only in auto mode and `bypassPermissions` mode, and only when Claude Code directs Claude to edit files through Bash. Set `bashEditDiffEnabled` to `false` to turn the recording off. Background commands and read-only commands carry no diff.

Your [PostToolUse hook](#posttooluse) then receives the changed files in `tool_response.bashEditDiff`. The list covers what changed under the repository while the command ran. Files that Git ignores and files in submodules aren't listed. Requires Claude Code v2.1.269 or later.

> [!NOTE]
>
> The list is best effort and in public beta. Claude Code can miss a change, include a file that another process changed at the same time, or stop at its size limits. The field shape may change. Use the list to find what to review, not to enforce a policy.

The `changedFiles`, `createdFiles`, `deletedFiles`, and `files` fields list what the command changed.

| Field | Type | Example | Description |
| :- | :- | :- | :- |
| `changedFiles` | array | `["/path/to/src/app.ts"]` | Absolute paths of the files the command changed, at most 200. Present whenever `files` holds a diff or `moreFiles` is above zero |
| `createdFiles`, `deletedFiles` | array | `["/path/to/src/new.ts"]` | The paths in `changedFiles` that Claude Code can tell were created or deleted. Each field is absent when empty. Requires Claude Code v2.1.335 or later |
| `files` | array | `[{"filePath": "/path/to/src/app.ts", "hunks": [...]}]` | Diffs of up to 5 changed files, for display. `created` or `deleted` is `true` for a file the command added or removed |
| `moreFiles` | number | `2` | Count of changed files with no diff in `files` |
| `unavailable` | boolean | `true` | Set when the diff is incomplete or couldn't be taken |
| `skipped` | boolean | `true` | Set for a Git command that moves the working tree, such as `git checkout` or `git stash`, so Claude Code takes no diff |
| `shared` | boolean | `true` | Set when another Bash tool call, such as a subagent's, ran in the same repository at the same time, so some listed changes may be that command's |

##### PowerShell

Executes PowerShell commands. See the [PowerShell tool](/docs/en/tools-reference#powershell-tool) for availability by platform.

The fields match the Bash tool, with the command string in `command`:

| Field | Type | Example | Description |
| :- | :- | :- | :- |
| `command` | string | `"Get-ChildItem -Recurse"` | The PowerShell command to execute |
| `description` | string | `"List files recursively"` | Optional description of what the command does |
| `timeout` | number | `120000` | Optional timeout in milliseconds |
| `run_in_background` | boolean | `false` | Whether to run the command in background |

Match `Bash|PowerShell` in hooks that inspect shell commands, so they cover both tools:

* On Windows, wherever the PowerShell tool is enabled, Claude treats PowerShell as the primary shell and routes shell commands through it.
* On Windows without Git Bash, the tool is enabled automatically and Claude Code doesn't register the Bash tool at all.
* A hook that matches only `Bash` never fires there.

##### Write

Creates or overwrites a file.

| Field | Type | Example | Description |
| :- | :- | :- | :- |
| `file_path` | string | `"/path/to/file.txt"` | Absolute path to the file to write |
| `content` | string | `"file content"` | Content to write to the file |

##### Edit

Replaces a string in an existing file.

| Field | Type | Example | Description |
| :- | :- | :- | :- |
| `file_path` | string | `"/path/to/file.txt"` | Absolute path to the file to edit |
| `old_string` | string | `"original text"` | Text to find and replace |
| `new_string` | string | `"replacement text"` | Replacement text |
| `replace_all` | boolean | `false` | Whether to replace all occurrences |

##### Read

Reads file contents.

| Field | Type | Example | Description |
| :- | :- | :- | :- |
| `file_path` | string | `"/path/to/file.txt"` | Absolute path to the file to read |
| `offset` | number | `10` | Optional line number to start reading from |
| `limit` | number | `50` | Optional number of lines to read |

##### Glob

Finds files matching a glob pattern.

| Field | Type | Example | Description |
| :- | :- | :- | :- |
| `pattern` | string | `"**/*.ts"` | Glob pattern to match files against |
| `path` | string | `"/path/to/dir"` | Optional directory to search in. Defaults to current working directory |

##### Grep

Searches file contents with regular expressions.

| Field | Type | Example | Description |
| :- | :- | :- | :- |
| `pattern` | string | `"TODO.*fix"` | Regular expression pattern to search for |
| `path` | string | `"/path/to/dir"` | Optional file or directory to search in |
| `glob` | string | `"*.ts"` | Optional glob pattern to filter files |
| `output_mode` | string | `"content"` | `"content"`, `"files_with_matches"`, or `"count"`. Defaults to `"files_with_matches"` |
| `-i` | boolean | `true` | Case insensitive search |
| `multiline` | boolean | `false` | Enable multiline matching |

##### WebFetch

Fetches and processes web content.

| Field | Type | Example | Description |
| :- | :- | :- | :- |
| `url` | string | `"https://example.com/api"` | URL to fetch content from |
| `prompt` | string | `"Extract the API endpoints"` | Prompt to run on the fetched content |
| `offset` | number | `100000` | Optional number of characters to skip from the start of the page. Claude sets it to keep reading a long page. Requires Claude Code v2.1.290 or later |

##### WebSearch

Searches the web.

| Field | Type | Example | Description |
| :- | :- | :- | :- |
| `query` | string | `"react hooks best practices"` | Search query |
| `allowed_domains` | array | `["docs.example.com"]` | Optional: only include results from these domains |
| `blocked_domains` | array | `["spam.example.com"]` | Optional: exclude results from these domains |
| `mode` | string | `"extended"` | Optional: search type. `"standard"` requests a lighter search and `"extended"` the full search. Some sessions don't send `mode`, and a call without it runs the full search. Requires Claude Code v2.1.282 or later |

##### Agent

Spawns a [subagent](/docs/en/sub-agents).

| Field | Type | Example | Description |
| :- | :- | :- | :- |
| `prompt` | string | `"Find all API endpoints"` | The task for the agent to perform |
| `description` | string | `"Find API endpoints"` | Short description of the task |
| `subagent_type` | string | `"Explore"` | Type of specialized agent to use |
| `model` | string | `"sonnet"` | Optional model alias to override the default |

When a foreground Agent call completes, your [PostToolUse hook](#posttooluse) receives the subagent's result and run telemetry in `tool_response`. Read these fields to inspect the run; for token and cost rollups across subagents, use the [token and cost counters](/docs/en/monitoring-usage#token-counter) filtered to `query_source` `"subagent"`, since `totalTokens` and `usage` cover the final request only:

| Field | Type | Example | Description |
| :- | :- | :- | :- |
| `status` | string | `"completed"` | `"completed"` for foreground subagents, `"async_launched"` for background subagents. For which subagents run each way, see [Run subagents in foreground or background](/docs/en/sub-agents#run-subagents-in-foreground-or-background) |
| `agentId` | string | `"a4d2c8f1e0b3a297"` | Identifier for the subagent run |
| `content` | array | `[{"type": "text", "text": "Found 12 endpoints..."}]` | The subagent's final text blocks, or, for a subagent whose report goes through `SubagentHandback`, a short note about that hand-back in their place |
| `resolvedModel` | string | `"claude-sonnet-4-5"` | Model the subagent started on, which may differ from the requested model |
| `modelsUsed` | array | `["claude-sonnet-4-5", "claude-haiku-4-5"]` | Models used in order, with consecutive repeats collapsed; set only when the model was swapped mid-run |
| `totalTokens` | number | `12450` | Token count from the subagent's final API request: input, output, and cache tokens combined. This isn't a total across the whole run |
| `totalDurationMs` | number | `48211` | Wall-clock duration of the subagent run |
| `totalToolUseCount` | number | `7` | Count of tool calls the subagent made, excluding `SubagentHandback` |
| `usage` | object | `{"input_tokens": 8320, ...}` | Per-type token breakdown of the final API request: `input_tokens`, `output_tokens`, `cache_creation_input_tokens`, `cache_read_input_tokens` |

On Claude Code v2.1.271 or later, a subagent that runs with the [`SubagentHandback`](/docs/en/tools-reference) tool, which Claude Code provides in [auto mode](/docs/en/permission-modes#eliminate-prompts-with-auto-mode), delivers its report through that tool rather than returning it as text. The `content` field of its `completed` result then carries a short note about that hand-back rather than the report itself. To read the report, match a `PreToolUse` or `PostToolUse` hook on `SubagentHandback` and read `tool_input.message`.

For background subagents, the tool returns when the task moves to the background, so `tool_response` carries no usage fields: a background launch returns immediately, and a foreground task that Claude Code backgrounds mid-run returns at that transition. It has `status: "async_launched"`, `agentId`, `description`, `prompt`, `outputFile`, and `resolvedModel`.

On a `completed` response, `resolvedModel` names the model the subagent started on, which can differ from the `model` value in `tool_input`, such as when `availableModels` or another override applies. On an `async_launched` response, `resolvedModel` names the model in use when the agent moved to the background, so a swap that happened before backgrounding is reflected there.

##### AskUserQuestion

Asks the user one to four multiple-choice questions.

| Field | Type | Example | Description |
| :- | :- | :- | :- |
| `questions` | array | `[{"question": "Which framework?", "header": "Framework", "options": [{"label": "React", "description": "Component library"}, {"label": "Vue", "description": "Progressive framework"}], "multiSelect": false}]` | Questions to present, each with a `question` string, short `header`, `options` array, and optional `multiSelect` flag |
| `answers` | object | `{"Which framework?": "React"}` | Optional. Maps question text to the selected option label. Multi-select answers join labels with commas. To answer from your hook, [return this field in `updatedInput`](#allow-with-updatedinput) |

##### ExitPlanMode

Presents a plan and asks the user to approve it before Claude leaves [plan mode](/docs/en/permission-modes#analyze-before-you-edit-with-plan-mode). Claude writes the plan to a file first, and your hook receives the file's content and path.

| Field | Type | Example | Description |
| :- | :- | :- | :- |
| `plan` | string | `"## Refactor auth\n1. Extract..."` | Plan content in Markdown |
| `planFilePath` | string | `"/Users/.../plans/refactor-auth.md"` | Path to the plan file |
| `allowedPrompts` | array | `[{"tool": "Bash", "prompt": "run tests"}]` | Deprecated. Claude Code accepts the field but ignores it |

You can work with the plan from a hook in these ways:

* **Change the plan**: from a `PreToolUse` hook, write your changes to the file at `planFilePath`. If your hook's `tool_input` has that field, Claude Code re-reads the file after your hooks run and ignores the plan content and path in your `updatedInput`.
* **Skip the approval prompt**: from a `PreToolUse` hook, [allow the call](#allow-with-updatedinput) and set `updatedInput` to the tool input that you received.
* **Read the plan after the tool runs**: use a `PostToolUse` hook. The content is in `tool_response.plan`, and the path is in `tool_response.filePath`.

When [`/plan` opens a sidebar](/docs/en/permission-modes#plan-in-a-sidebar), Claude carries out the plan without calling `ExitPlanMode`. If a hook in a settings file or a plugin's `hooks/hooks.json` names that tool in its [matcher](#matcher-patterns) when the session starts, `/plan` enters plan mode instead.

[Turn off the sidebar](/docs/en/permission-modes#plan-in-a-sidebar) if you review plans another way, such as a skill's hook, a `*` matcher, or a permission rule on `ExitPlanMode`.

#### PreToolUse decision control

`PreToolUse` hooks can control whether a tool call proceeds. Unlike other hooks that use a top-level `decision` field, PreToolUse returns its decision inside a `hookSpecificOutput` object. This gives it richer control: four outcomes (allow, deny, ask, or defer) plus the ability to modify tool input before execution.

To allow or rewrite a Monitor command, see [Match Monitor commands](#match-monitor-commands). For what `"allow"` does in auto mode, see [Hook approvals in auto mode](/docs/en/permissions#hook-approvals-in-auto-mode).

| Field | Description |
| :- | :- |
| `permissionDecision` | `"allow"` skips the permission prompt, except for [actions no mode auto-approves](/docs/en/permission-modes#actions-no-mode-auto-approves) and [reads from network paths](/docs/en/permissions#network-paths). It doesn't skip approval for calls to [tools an Agent SDK app marks `always_ask`](/docs/en/agent-sdk/custom-tools#require-approval-for-specific-tools) either, unless the [permission mode approves the call](/docs/en/agent-sdk/typescript#permission-modes-that-can-approve-an-always_ask-call). `AskUserQuestion` and `ExitPlanMode` need [`updatedInput` paired with `"allow"`](#allow-with-updatedinput). For plan mode, see [Hook approvals in plan mode](/docs/en/permissions#hook-approvals-in-plan-mode). `"deny"` prevents the tool call. `"ask"` prompts the user to confirm. `"defer"` ends the turn so the tool can be resumed later, and requires [non-interactive mode](#defer-a-tool-call-for-later) with the `-p` flag. [Deny and ask rules](/docs/en/permissions#manage-permissions) are still evaluated regardless of what the hook returns |
| `permissionDecisionReason` | For `"ask"`, can be shown to the user in the permission prompt. When Claude Code [denies the call](/docs/en/headless#turn-off-permission-prompts-in-unattended-runs) in a `-p` run where no one can answer that prompt, Claude reads the reason instead. For `"deny"`, shown to Claude. For `"allow"` and `"defer"`, written to the [debug log](#debug-hooks) only |
| `updatedInput` | Modifies the tool's input parameters before execution, with [a limit for `ExitPlanMode`](#exitplanmode). Replaces the entire input object, so include unchanged fields alongside modified ones. Claude Code evaluates permission rules against the input your hook returns. Combine with `"allow"` to auto-approve, or `"ask"` to show the modified input to the user. For `"defer"`, ignored. With no `permissionDecision`, [auto mode can deny the changed call](#pretooluse-updatedinput-in-auto-mode) |
| `additionalContext` | String added to Claude's context alongside the tool result. See [Add context for Claude](#add-context-for-claude) |

When multiple PreToolUse hooks return different decisions, precedence is `deny` > `defer` > `ask` > `allow`.

A hook that blocks by exiting 2 routes the same way as `"deny"`: Claude sees the stderr message as the denial reason.

When a hook returns `"ask"`, the permission prompt displayed to the user includes a label identifying where the hook came from: `[settings]` for a hook from any settings file or from agent frontmatter, `[plugin:<name>]` for a plugin's hook, or `[skill]` for a hook from skill frontmatter. This helps users understand which configuration source is requesting confirmation.

```json theme={null}
{
  "hookSpecificOutput": {
    "hookEventName": "PreToolUse",
    "permissionDecision": "allow",
    "permissionDecisionReason": "My reason here",
    "updatedInput": {
      "field_to_modify": "new value"
    },
    "additionalContext": "Current environment: production. Proceed with caution."
  }
}
```

> [!NOTE]
>
> The top-level `decision` and `reason` fields are deprecated for PreToolUse.
>
> Use these replacements inside `hookSpecificOutput`:
>
> | Deprecated | Replacement |
> | :- | :- |
> | `decision: "approve"` | `permissionDecision: "allow"` |
> | `decision: "block"` | `permissionDecision: "deny"` |
> | `reason` | `permissionDecisionReason` |

#### PreToolUse `updatedInput` in auto mode

When your hook returns the `updatedInput` field with no `permissionDecision` field in [auto mode](/docs/en/permission-modes#eliminate-prompts-with-auto-mode), Claude Code can deny the call if [server-side classifier review](/docs/en/permission-modes#server-side-classifier-review) hasn't covered the changed input.

In interactive terminal sessions and VS Code sessions on a direct connection to the Anthropic API, the denial includes this text:

```text theme={null}
a hook changed this call's input after auto mode reviewed it
```

After a denial with this text, Claude can issue the changed call again so that the server reviews it. You can leave your hook as it is unless [Claude tells you in its reply that auto mode couldn't check the call](/docs/en/errors#hook-changed-input-after-review).

If Claude repeats the changed input exactly in its next response, your hook still runs:

* It can deny the call or send it to the permission prompt
* Any `updatedInput` it returns is dropped, so what runs is what the server reviewed

In the sessions that show this text, a [`command` hook](#command-hook-fields) in settings or a plugin's hooks file can change Bash, PowerShell, Monitor, Edit, Write, and NotebookEdit calls without this denial. The denial can still appear, such as when any hook changed an earlier call in the same Claude response or a Bash command asks to run outside the sandbox.

#### PreToolUse `ask` decisions in auto mode

In [auto mode](/docs/en/permission-modes#eliminate-prompts-with-auto-mode), a PreToolUse hook's `"ask"` normally sends the tool call to the permission prompt, and the [classifier](/docs/en/permission-modes#how-the-classifier-evaluates-actions) doesn't decide it. Some calls take a different path:

* **Calls that Claude Code's own checks flag too**: these include writes to [protected paths](/docs/en/permission-modes#protected-paths) and commands that ask to [run outside the sandbox](/docs/en/sandbox-setup#the-unsandboxed-retry-escape-hatch). The classifier can deny one of these calls before any prompt appears. If it approves, the call normally still goes to the prompt.
* **`SubagentHandback` calls**: this tool delivers a subagent's report. No prompt appears for it, and the call runs even if the classifier objects.

To stop a `SubagentHandback` call, return `"deny"`. Claude Code then tells the subagent, up to three times, that its report wasn't delivered and to call the tool again. If your hook keeps denying, the subagent ends without delivering a report through this tool, and the conversation waiting on it gets a note saying so.

#### Tools that require user interaction

`AskUserQuestion` and `ExitPlanMode` require user interaction. In [non-interactive mode](/docs/en/headless) with the `-p` flag, Claude Code offers them only when the run has a [permission host](/docs/en/headless#turn-off-permission-prompts-in-unattended-runs) to receive the prompt, such as an Agent SDK `canUseTool` callback.

To answer for the user, write a `PreToolUse` hook that does the following:

1. Reads the tool's input from stdin
2. Collects the answer through your own UI
3. Returns `permissionDecision: "allow"` together with `updatedInput` that holds the answer, so the tool runs without prompting

To answer [`AskUserQuestion`](#askuserquestion), return the original questions and add an `answers` object that maps each question's text to the chosen answer.

This output answers one question with `React`:

```json theme={null}
{
  "hookSpecificOutput": {
    "hookEventName": "PreToolUse",
    "permissionDecision": "allow",
    "updatedInput": {
      "questions": [
        {
          "question": "Which framework?",
          "header": "Framework",
          "options": [{"label": "React", "description": "Component library"}, {"label": "Vue", "description": "Progressive framework"}],
          "multiSelect": false
        }
      ],
      "answers": {"Which framework?": "React"}
    }
  }
}
```

If an MCP server marks a tool with [`_meta["anthropic/requiresUserInteraction"]`](/docs/en/mcp#require-approval-for-a-specific-tool), a hook that allows the call can't skip that tool's approval prompt, with or without `updatedInput`.

#### Defer a tool call for later

`"defer"` is for integrations that run `claude -p` as a subprocess and read its JSON output, such as an Agent SDK app or a custom UI built on top of Claude Code. It lets that calling process pause Claude at a tool call, collect input through its own interface, and resume where it left off.

If your hook returns `"defer"` for a call in the main conversation of an interactive terminal session, the call goes through the normal permission flow instead.

The `AskUserQuestion` tool is the typical case: Claude wants to ask the user something, but there is no terminal to answer in. A `-p` run offers `AskUserQuestion` only when it has a [permission host](/docs/en/headless#turn-off-permission-prompts-in-unattended-runs), such as an MCP tool you pass with `--permission-prompt-tool`, so start the run with one. The round trip works like this:

1. Claude calls `AskUserQuestion`. The `PreToolUse` hook fires.
2. The hook returns `permissionDecision: "defer"`. The tool doesn't execute. The turn ends with a result carrying `stop_reason: "tool_deferred"`, and the pending tool call stays in the transcript.
3. The calling process reads `deferred_tool_use` from the SDK result, surfaces the question in its own UI, and waits for an answer.
4. The calling process runs `claude -p --resume <session-id>` with the same permission host. The same tool call fires `PreToolUse` again.
5. The hook returns `permissionDecision: "allow"` with the answer in `updatedInput`. The tool executes and Claude continues.

To resume a deferred tool call when your hook is an [Agent SDK callback hook](/docs/en/agent-sdk/hooks), call `query()` with the session ID and no new prompt. Requires TypeScript SDK v0.3.339 or later, or Python SDK v0.2.191 or later.

This example resumes the session with the same hooks and [`canUseTool` callback](/docs/en/agent-sdk/user-input) that you passed the first time:

```python Python theme={null}
from claude_agent_sdk import ClaudeAgentOptions, query


async def no_prompt():
    return
    yield  # Makes this function an async generator


async def resume_deferred_call(session_id, hooks, can_use_tool):
    options = ClaudeAgentOptions(
        resume=session_id, hooks=hooks, can_use_tool=can_use_tool
    )
    async for message in query(prompt=no_prompt(), options=options):
        print(message)
```

```typescript TypeScript theme={null}
import { query } from "@anthropic-ai/claude-agent-sdk";

async function* noPrompt() {}

for await (const message of query({
  prompt: noPrompt(),
  options: { resume: sessionId, hooks, canUseTool }
})) {
  console.log(message);
}
```

The `deferred_tool_use` field carries the tool's `id`, `name`, and `input`:

```json theme={null}
{
  "type": "result",
  "subtype": "success",
  "stop_reason": "tool_deferred",
  "session_id": "abc123",
  "deferred_tool_use": {
    "id": "toolu_01abc",
    "name": "AskUserQuestion",
    "input": { "questions": [{ "question": "Which framework?", "header": "Framework", "options": [{"label": "React", "description": "Component library"}, {"label": "Vue", "description": "Progressive framework"}], "multiSelect": false }] }
  }
}
```

There is no timeout or retry limit. The session stays on disk until the [`cleanupPeriodDays`](/docs/en/settings-reference#cleanupperioddays) [retention sweep](/docs/en/claude-directory#cleaned-up-automatically) deletes it, after 30 days by default.

If the answer isn't ready when you resume, the hook can return `"defer"` again. If you sent a prompt with that resume, Claude answers it without the tool's result and doesn't run the call. Resume without a prompt until the hook returns `"allow"` or `"deny"`.

> [!NOTE]
>
> To resume a deferred session in plan mode, pass [`--permission-prompt-tool`](/docs/en/cli-reference#cli-flags) along with `--resume` so that Claude Code can present the plan for approval. For the other conditions, see [Resume in plan mode with `-p`](/docs/en/sessions#resume-in-plan-mode-with-p). Requires Claude Code v2.1.246 or later.
>
> When you resume with `-p`, Claude Code doesn't restore any other stored permission mode. It starts the run in the permission mode a new `claude -p` run would start in, so pass `--permission-mode` or `--dangerously-skip-permissions` again if the deferred session used one.

##### Defer several tool calls in one response

If your hook returns `"defer"` when Claude makes several tool calls in one response, at most one call stays pending. The `deferred_tool_use` field names that call, the first one your hook deferred. Claude Code refuses any other call your hook deferred and tells Claude to make the call again. Your hook runs again on the repeated call. Before v2.1.349, Claude Code kept one deferred call and didn't run the others.

If Claude Code [retries the response without streaming](/docs/en/errors#streaming-response-ended-before-any-complete-data-was-received), it refuses every call your hook deferred and tells Claude to make each again, so none stays pending. Before v2.1.349, those calls went through the normal permission flow.

##### Resume when a deferred tool is unavailable

A result with `stop_reason: "tool_deferred_unavailable"` means a deferred call's tool isn't available in the resumed session, for example because its MCP server isn't connected. Your `PreToolUse` hook doesn't fire, and the result's `deferred_tool_use` field names the tool.

While the call is pending, any prompt you send doesn't reach Claude and the run exits with code 1. The `result` field starts with `<tool> isn't available, so its deferred call didn't run.` Run the call, or drop it so that it doesn't run:

* **To run the call**: make the tool available and resume again.
* **To drop the call**: resume with a prompt and [`CLAUDE_CODE_DROP_UNAVAILABLE_DEFERRED_TOOL`](/docs/en/env-vars#variables) set to `1`. Claude receives an error as the call's result and answers your prompt. When you resume later, no call is pending.

When you drop the call, the run writes the `tool_deferred_unavailable` result with an empty `result` field, then Claude's answer in a second result. It exits with code 0 unless that answer is an error. If you set the variable and send no prompt, the run still drops the call and exits with code 1.

Before v2.1.319, Claude Code answered a prompt without the tool's result and dropped the call. On those versions, send a new prompt once the tool is available.

### PermissionRequest

Runs when Claude Code is about to ask you for permission to use a tool. For a call that reaches a `--permission-prompt-tool` or the Agent SDK's [`canUseTool` callback](/docs/en/agent-sdk/permissions), the hooks run alongside your host, and whichever decides first applies.
Use [PermissionRequest decision control](#permissionrequest-decision-control) to allow or deny on behalf of the user.

In a `-p` run outside [`dontAsk` mode](/docs/en/permission-modes#allow-only-pre-approved-tools-with-dontask-mode) with no [permission host](/docs/en/headless#turn-off-permission-prompts-in-unattended-runs), nobody can answer a permission prompt. A call that would prompt you is denied there unless something approves it, such as a PermissionRequest hook.

Use this event when you need a signal the moment Claude asks for permission to use a tool. Claude Code runs a [Notification](#notification) hook with the `permission_prompt` type only after the prompt has waited about six seconds.

Claude Code doesn't run PermissionRequest hooks for a sandboxed command's [network request](/docs/en/sandboxing#network-isolation). To get a signal for that prompt, use the `permission_prompt` notification type.

Matches on tool name, same values as PreToolUse.

#### PermissionRequest input

PermissionRequest hooks receive `tool_name` and `tool_input` fields like PreToolUse hooks, but without `tool_use_id`. For an MCP tool, they also receive the [`mcp_server`](#pretooluse-input) object. An optional `permission_suggestions` array contains the [permission updates](#permission-update-entries) Claude Code suggests for this request, such as adding an allow rule or changing the permission mode.

The `permission_suggestions` array isn't an exact list of the options you see, because each permission dialog builds its own options. Some dialogs, such as the one for file edits, don't read the array at all and derive their options from the request itself. A dialog that does read it can still withhold an option whose suggestion stays in the array, for example when [`allowManagedPermissionRulesOnly`](/docs/en/settings-reference#allowmanagedpermissionrulesonly) hides rule-saving options. It can also offer options that have no suggestion entry, such as [**Yes, and switch to auto mode**](/docs/en/permission-modes#switch-permission-modes), which changes the permission mode directly rather than through a permission update.

PreToolUse hooks run before every tool call, whether or not it needs permission. PermissionRequest hooks run only when Claude Code is about to ask you for permission, or when it would otherwise auto-deny a call that can't prompt. Neither event fires for [`EndConversation`](/docs/en/tools-reference#endconversation-tool-behavior).

```json theme={null}
{
  "session_id": "abc123",
  "transcript_path": "/Users/.../.claude/projects/.../00893aaf-19fa-41d2-8238-13269b9b3ca0.jsonl",
  "cwd": "/Users/...",
  "permission_mode": "default",
  "hook_event_name": "PermissionRequest",
  "tool_name": "Bash",
  "tool_input": {
    "command": "rm -rf node_modules",
    "description": "Remove node_modules directory"
  },
  "permission_suggestions": [
    {
      "type": "addRules",
      "rules": [{ "toolName": "Bash", "ruleContent": "rm -rf node_modules" }],
      "behavior": "allow",
      "destination": "localSettings"
    }
  ]
}
```

#### PermissionRequest decision control

`PermissionRequest` hooks can allow or deny permission requests. In addition to the [JSON output fields](#json-output) available to all hooks, your hook script can return a `decision` object with these event-specific fields:

| Field | Description |
| :- | :- |
| `behavior` | `"allow"` grants the permission, `"deny"` denies it. The hook can't approve what a deny rule refuses, unless a mod overrides the rule: see [Precedence among rules, hooks, and mods](/docs/en/permissions#precedence-among-rules-hooks-and-mods). For a hook in a skill, command, or subagent, see [Hook approvals in auto mode](/docs/en/permissions#hook-approvals-in-auto-mode) |
| `updatedInput` | For `"allow"` only: modifies the tool's input parameters before execution. Replaces the entire input object, so include unchanged fields alongside modified ones. The modified input is re-evaluated against deny and ask rules. `AskUserQuestion` and `ExitPlanMode` [need this field](#allow-with-updatedinput) |
| `updatedPermissions` | For `"allow"` only: array of [permission update entries](#permission-update-entries) to apply, such as adding an allow rule or changing the session permission mode |
| `message` | For `"deny"` only: tells Claude why the permission was denied |
| `interrupt` | For `"deny"` only: if `true`, stops Claude |

To allow or rewrite a Monitor command, see [Match Monitor commands](#match-monitor-commands).

Claude Code doesn't read exit code 2 as a decision on this event. To grant or deny the request, return the `decision` object.

```json theme={null}
{
  "hookSpecificOutput": {
    "hookEventName": "PermissionRequest",
    "decision": {
      "behavior": "allow",
      "updatedInput": {
        "command": "npm run lint"
      }
    }
  }
}
```

#### Permission update entries

To change permission rules, the permission mode, or working directories when your hook allows a request, return an array of entries in the `updatedPermissions` field. The [`permission_suggestions` input field](#permissionrequest-input) uses the same entries, so your hook can return one as is.

An entry's `type` field determines its other fields:

| `type` | Fields | Effect |
| :- | :- | :- |
| `addRules` | `rules`, `behavior`, `destination` | Adds permission rules. `behavior` is `"allow"`, `"deny"`, or `"ask"` |
| `replaceRules` | `rules`, `behavior`, `destination` | Replaces all rules of the given `behavior` at the `destination` with the provided `rules` |
| `removeRules` | `rules`, `behavior`, `destination` | Removes matching rules of the given `behavior` |
| `setMode` | `mode`, `destination` | Changes the permission mode. Valid modes are `default`, `auto`, `acceptEdits`, `dontAsk`, `bypassPermissions`, `plan`, and `manual` as an alias for `default` |
| `addDirectories` | `directories`, `destination` | Adds working directories. `directories` is an array of path strings |
| `removeDirectories` | `directories`, `destination` | Removes working directories |

##### Write permission rules as objects

In an entry's `rules` array, write each [permission rule](/docs/en/permissions#permission-rule-syntax) as an object.

Put the tool's name in `toolName` and any specifier in `ruleContent`:

* `Bash(npm test)`: `{ "toolName": "Bash", "ruleContent": "npm test" }`
* `Bash` or `Bash(*)`: `{ "toolName": "Bash" }`, because both match the whole tool
* `mcp__github__get_issue`: `{ "toolName": "mcp__github__get_issue" }`, because an allow rule for an [MCP tool](/docs/en/permissions#mcp) matches only when you omit `ruleContent`

##### When a `setMode` entry is ignored

In [Claude Desktop v5.1231.0](/docs/en/desktop#check-your-version) or later, Claude Code ignores a hook's `setMode` entry in local sessions and in SSH sessions to macOS or Linux. After your hook approves, [select a permission mode that Desktop lists](/docs/en/desktop#choose-a-permission-mode).

> [!NOTE]
>
> `setMode` with `bypassPermissions` only takes effect if you launched the session with bypass mode already available: `--dangerously-skip-permissions`, `--permission-mode bypassPermissions`, `--allow-dangerously-skip-permissions`, or `permissions.defaultMode: "bypassPermissions"` in [user, `--settings`, or managed settings](/docs/en/settings-reference#permissions-defaultmode). Otherwise the update is a no-op. The update is also a no-op when [`permissions.disableBypassPermissionsMode`](/docs/en/permissions#managed-settings) disables the mode, or when the session starts in [restricted mode](/docs/en/cli-reference#cli-flags).
>
> `bypassPermissions` is never persisted as `defaultMode` regardless of `destination`.

##### Choose where a permission update is saved

Set the `destination` field on every entry to choose whether Claude Code saves the change to a settings file:

| `destination` | Writes to |
| :- | :- |
| `session` | no settings file |
| `localSettings` | `.claude/settings.local.json` |
| `projectSettings` | `.claude/settings.json` |
| `userSettings` | `~/.claude/settings.json` |

### PostToolUse

Runs immediately after a tool completes successfully. In the main conversation, `PostToolUse` hooks from [managed settings](/docs/en/managed-settings) also run after some failed calls, so write them to handle both.

Matches on tool name, same values as PreToolUse.

Match more broadly when the tool name isn't the right filter:

* To run a hook after any tool completes successfully, omit the `matcher` or set it to `"*"`. Your hook can then find what changed, for example by running `git status --porcelain`.
* To cover tool calls that fail, add the same hook under [PostToolUseFailure](#posttoolusefailure).
* To run a hook when a specific file changes on disk, whatever wrote it, use [FileChanged](#filechanged). Claude Code doesn't run a `PostToolUse` hook matching `Edit|Write` when a `Bash` command or a process outside Claude Code rewrites the same file.

#### PostToolUse after an interrupt

If a `PostToolUse` hook stops early after you send a message or interrupt during a tool call, check whether you pressed `Ctrl+Enter`, `Enter`, or `Esc`:

* **`Ctrl+Enter`**: if pressing it [ends the turn](/docs/en/interactive-mode#when-claude-code-sends-what-you-queued) while a tool is running and the tool finishes, your PostToolUse hooks run on its result and have 10 seconds to finish. For these hooks, the key acts as `Esc` in some cases, for example:
  * You queued a `!` command ahead of your messages
  * Background tasks are disabled, for example with [`CLAUDE_CODE_DISABLE_BACKGROUND_TASKS`](/docs/en/env-vars#variables)
* **`Enter`**: a message you queue with `Enter` doesn't interrupt the turn, so the hooks keep their usual `timeout`.
* **`Esc`**: you cancel the hooks at once, so send the message with `Enter` or `Ctrl+Enter` when the hooks have to run.

When the 10 seconds are up, Claude Code kills a command hook that is still running, whatever its [`timeout`](#common-fields). To let a longer command hook finish, run it with [`async: true`](#run-hooks-in-the-background), which means the hook can't block or rewrite the result.

Before v2.1.319, the hooks didn't start after you interrupted the turn with a message, and a running hook was stopped.

#### PostToolUse input

The input includes both `tool_input`, the arguments sent to the tool, and `tool_response`, the result it returned. The exact schema for both depends on the tool. For a failed call, `tool_response` is the error text as a string. For an MCP tool, the input also carries the [`mcp_server`](#pretooluse-input) object.

```json theme={null}
{
  "session_id": "abc123",
  "transcript_path": "/Users/.../.claude/projects/.../00893aaf-19fa-41d2-8238-13269b9b3ca0.jsonl",
  "cwd": "/Users/...",
  "permission_mode": "default",
  "hook_event_name": "PostToolUse",
  "tool_name": "Write",
  "tool_input": {
    "file_path": "/path/to/file.txt",
    "content": "file content"
  },
  "tool_response": {
    "filePath": "/path/to/file.txt",
    "type": "create"
  },
  "tool_use_id": "toolu_01ABC123...",
  "duration_ms": 12
}
```

| Field | Description |
| :- | :- |
| `duration_ms` | Optional. Tool execution time in milliseconds. Excludes time spent in permission prompts and PreToolUse hooks |

#### PostToolUse decision control

`PostToolUse` hooks can provide feedback to Claude after tool execution. In addition to the [JSON output fields](#json-output) available to all hooks, your hook script can return these event-specific fields:

| Field | Description |
| :- | :- |
| `decision` | `"block"` adds the `reason` next to the tool result. Claude still sees the original output; to replace it, use `updatedToolOutput` |
| `reason` | Explanation shown to Claude when `decision` is `"block"` |
| `additionalContext` | String added to Claude's context alongside the tool result. See [Add context for Claude](#add-context-for-claude) |
| `classifierContext` | Short note about this call's result for the [auto mode](/docs/en/permission-modes#eliminate-prompts-with-auto-mode) classifier rather than for Claude. See [Annotate a result for the auto mode classifier](#annotate-a-result-for-the-auto-mode-classifier). Requires Claude Code v2.1.236 or later |
| `updatedToolOutput` | Replaces the tool's output with the provided value before it is sent to Claude. The value must match the tool's output shape. In a [Cowork](https://claude.com/docs/cowork/overview) cloud session, Claude Code ignores this field and `updatedMCPToolOutput` for some tools, such as `AskUserQuestion` and `ExitPlanMode`. Claude then reads the original result |
| `updatedMCPToolOutput` | Replaces the output for [MCP tools](#match-mcp-tools) only. Prefer `updatedToolOutput`, which also works for built-in tools |

The example below replaces the output of a `Bash` call. The replacement value matches the `Bash` tool's output shape:

```json theme={null}
{
  "hookSpecificOutput": {
    "hookEventName": "PostToolUse",
    "additionalContext": "Additional information for Claude",
    "updatedToolOutput": {
      "stdout": "[redacted]",
      "stderr": "",
      "interrupted": false,
      "isImage": false
    }
  }
}
```

> [!WARNING]
>
> The tool has already run by the time the hook fires, so any files written, commands executed, or network requests sent have already taken effect. [OpenTelemetry tool spans](/docs/en/monitoring-usage#tool-output-span-event) can also capture the original output before the hook runs. To prevent or modify a tool call before it runs, use a [PreToolUse](#pretooluse) hook instead.
>
> If your replacement value doesn't match a built-in tool's output shape, Claude can get what the tool returned instead of your replacement. Built-in tools return structured objects rather than plain strings. For example, the `Bash` tool returns an object with `stdout`, `stderr`, `interrupted`, and `isImage` fields. For an MCP tool, return a string or an array of content blocks, such as `[{"type": "text", "text": "[redacted]"}]`.

#### Annotate a result for the auto mode classifier

Return `classifierContext` to send a short note about the tool call's result to the [auto mode](/docs/en/permission-modes#eliminate-prompts-with-auto-mode) classifier rather than to Claude. The note is for the classifier's review of later actions. The field requires Claude Code v2.1.236 or later.

The example below tells the classifier where a query's output came from:

```json theme={null}
{
  "hookSpecificOutput": {
    "hookEventName": "PostToolUse",
    "classifierContext": "This query ran against the staging database, not production."
  }
}
```

How much weight the classifier gives the note depends on where you configured the hook:

* **Hooks configured in Claude Code**: for hooks from settings files, plugins, skills, and agent frontmatter, the classifier treats the note as unverified, application-provided context. The note never establishes user intent, and if it claims you approved or requested something, the classifier checks that claim against your own messages in the conversation
* **In-process Agent SDK callbacks**: when an application embedding Claude Code registers the hook as a [TypeScript SDK callback](/docs/en/agent-sdk/hooks) and returns the note during the live session, the classifier may weigh a user statement relayed in the note as user intent. Such a statement can satisfy a consent requirement the classifier would accept from a message you send, but it never lifts a block that your own message couldn't lift either. After a session resumes, Claude Code treats restored notes as unverified context. When hooks from both groups annotate the same call, the classifier treats the combined note as unverified

Claude Code applies these limits when delivering the note:

* **Length**: Claude Code caps the notes for one tool call at 2,000 characters and truncates the rest. The cap is shared across every hook that responds to that call
* **Synchronous responses only**: Claude Code ignores the field in the response of a hook that [runs in the background](#run-hooks-in-the-background), because that response arrives after Claude Code records the tool result
* **Read-only tools**: Claude Code discards a note attached to a call to some read-only tools, including `Read`, `Grep`, and `Glob`
* **Interaction with rewrites**: when the note describes output you're replacing with `updatedToolOutput`, return both fields in the same hook response. Claude Code drops the note if that rewrite is rejected or another hook's rewrite replaces it. Claude Code delivers a note you return without a rewrite even when another hook rewrites the output

> [!WARNING]
>
> The classifier reads content you place in `classifierContext` as information from the application hosting the session, so don't copy untrusted tool output or third-party text into it. Keep the note to a short assertion about this one call, such as a fact about its origin or a user statement about it; don't use the field to deliver unrelated messages or a stream of events.

### PostToolUseFailure

Runs when a tool that started executing fails: the tool threw an error, or an MCP tool returned an error result. Use this to log failures, send alerts, or provide corrective feedback to Claude.

Matches on tool name, same values as PreToolUse.

> [!NOTE]
>
> This event doesn't fire for tool calls rejected before execution: an unknown tool name, input that fails schema or tool-specific validation, or a permission denial. Validation rejections are returned as `tool_use_error` results and happen before hooks run, so they fire neither `PreToolUse` nor `PostToolUseFailure`. Permission denials fire `PreToolUse` but not this event; see [PermissionDenied](#permissiondenied).

#### PostToolUseFailure input

PostToolUseFailure hooks receive the same `tool_name` and `tool_input` fields as PostToolUse, along with error information as top-level fields. For an MCP tool, they also receive the [`mcp_server`](#pretooluse-input) object. For example, a failed `npm test` command might deliver:

```json theme={null}
{
  "session_id": "abc123",
  "transcript_path": "/Users/.../.claude/projects/.../00893aaf-19fa-41d2-8238-13269b9b3ca0.jsonl",
  "cwd": "/Users/...",
  "permission_mode": "default",
  "hook_event_name": "PostToolUseFailure",
  "tool_name": "Bash",
  "tool_input": {
    "command": "npm test",
    "description": "Run test suite"
  },
  "tool_use_id": "toolu_01ABC123...",
  "error": "Exit code 1\nError: Cannot find module 'express'",
  "is_interrupt": false,
  "duration_ms": 4187
}
```

| Field | Description |
| :- | :- |
| `error` | String describing what went wrong. The format depends on the tool that failed |
| `is_interrupt` | Optional boolean. True when the failure reached Claude Code as an abort rather than as an error the tool reported. Cancelling a running tool does not fire this hook; the tool result carries the interruption message instead |
| `duration_ms` | Optional. Tool execution time in milliseconds. Excludes time spent in permission prompts and PreToolUse hooks |

The `error` string is generally the same text Claude receives as the failed tool's result. Its format varies by tool and failure. Key your hook on `tool_name`, `is_interrupt`, and the `Exit code N` first line; treat the rest of the string as display text, not a stable format.

* For Bash and PowerShell, a command that ran and exited produces a first line `Exit code N`, then any output the command produced as one block with stdout and stderr interleaved
* A payload may also carry a bare failure message with no exit-code line, when Claude Code could not start the shell process itself
* Claude Code middle-truncates long strings around a `... [N characters truncated] ...` marker, and can insert lines of its own, such as `Command timed out after 2m 0s`

#### PostToolUseFailure decision control

`PostToolUseFailure` hooks can provide context to Claude after a tool failure. In addition to the [JSON output fields](#json-output) available to all hooks, your hook script can return these event-specific fields:

| Field | Description |
| :- | :- |
| `additionalContext` | String added to Claude's context alongside the error. See [Add context for Claude](#add-context-for-claude) |

```json theme={null}
{
  "hookSpecificOutput": {
    "hookEventName": "PostToolUseFailure",
    "additionalContext": "Additional information about the failure for Claude"
  }
}
```

### PostToolBatch

Runs once after every tool call in a batch has resolved, before Claude Code sends the next request to the model. `PostToolUse` fires once per tool, which means it fires concurrently when Claude makes parallel tool calls. `PostToolBatch` fires exactly once with the full batch, so it is the right place to inject context that depends on the set of tools that ran rather than on any single tool. There is no matcher for this event.

#### PostToolBatch input

In addition to the [common input fields](#common-input-fields), PostToolBatch hooks receive `tool_calls`, an array describing every tool call in the batch:

```json theme={null}
{
  "session_id": "abc123",
  "transcript_path": "/Users/.../.claude/projects/.../00893aaf-19fa-41d2-8238-13269b9b3ca0.jsonl",
  "cwd": "/Users/...",
  "permission_mode": "default",
  "hook_event_name": "PostToolBatch",
  "tool_calls": [
    {
      "tool_name": "Read",
      "tool_input": {"file_path": "/.../ledger/accounts.py"},
      "tool_use_id": "toolu_01...",
      "tool_response": "1\tfrom __future__ import annotations\n2\t..."
    },
    {
      "tool_name": "Read",
      "tool_input": {"file_path": "/.../ledger/transactions.py"},
      "tool_use_id": "toolu_02...",
      "tool_response": "1\tfrom __future__ import annotations\n2\t..."
    }
  ]
}
```

Each `tool_response` contains the content of that call's `tool_result` block. The value is a serialized string or content-block array.

#### PostToolBatch decision control

`PostToolBatch` hooks can inject context for Claude. In addition to the [JSON output fields](#json-output) available to all hooks, your hook script can return these event-specific fields:

| Field | Description |
| :- | :- |
| `additionalContext` | Context string injected once before the next model call. See [Add context for Claude](#add-context-for-claude) for delivery details, what to put in it, and how resumed sessions handle past values |

```json theme={null}
{
  "hookSpecificOutput": {
    "hookEventName": "PostToolBatch",
    "additionalContext": "These files are part of the ledger module. Run pytest before marking the task complete."
  }
}
```

Returning `decision: "block"` or `continue: false` stops the agentic loop before the next model call. The blocking message comes from the JSON `reason` or `stopReason`, or from stderr on exit 2. You see it as a warning in the transcript, and it stays in the conversation, so Claude sees it when the conversation continues.

### PermissionDenied

Runs when the [auto mode](/docs/en/permission-modes#eliminate-prompts-with-auto-mode) classifier denies a tool call. That includes a denial with no verdict because [a safety check separate from auto mode refused the classifier's own request](/docs/en/errors#auto-mode-cannot-determine-the-safety-of-an-action) or the classifier's response didn't parse. Use PermissionDenied to log denials, adjust configuration, or tell the model it may retry the tool call.

The hook doesn't run when you deny a permission dialog, when a `PreToolUse` hook blocks a call, or when a `deny` rule matches.

Matches on tool name, same values as PreToolUse.

#### PermissionDenied input

In addition to the [common input fields](#common-input-fields), PermissionDenied hooks receive `tool_name`, `tool_input`, `tool_use_id`, and `reason`. For an MCP tool, they also receive the [`mcp_server`](#pretooluse-input) object.

```json theme={null}
{
  "session_id": "abc123",
  "transcript_path": "/Users/.../.claude/projects/.../00893aaf-19fa-41d2-8238-13269b9b3ca0.jsonl",
  "cwd": "/Users/...",
  "permission_mode": "auto",
  "hook_event_name": "PermissionDenied",
  "tool_name": "Bash",
  "tool_input": {
    "command": "rm -rf /tmp/build",
    "description": "Clean build directory"
  },
  "tool_use_id": "toolu_01ABC123...",
  "reason": "[Irreversible Local Destruction]"
}
```

| Field | Description |
| :- | :- |
| `reason` | The denial reason |

When you log denials, you see text such as the following in the `reason` field:

* **Classifier verdict**: in most sessions, the matched [policy](/docs/en/auto-mode-config#fix-a-policy-denial) or rule in square brackets, such as `[Destructive or Unwanted Actions]`. See [Review denials](/docs/en/auto-mode-config#review-denials) for the other forms.
* **[No verdict from the classifier](#permissiondenied-decision-control)**: starts with `Auto mode could not evaluate this action and is blocking it for safety`
* **Classifier model unavailable, or a [server check that failed or timed out](/docs/en/errors#the-server-returned-no-safety-verdict)**: the text `Classifier unavailable`

#### PermissionDenied decision control

PermissionDenied hooks can tell the model it may retry the denied tool call. Return a JSON object with `hookSpecificOutput.retry` set to `true`:

```json theme={null}
{
  "hookSpecificOutput": {
    "hookEventName": "PermissionDenied",
    "retry": true
  }
}
```

When `retry` is `true`, Claude Code adds a message to the conversation telling the model it may retry the tool call. Claude Code doesn't reverse the denial itself. If your hook doesn't return JSON, or returns `retry: false`, the denial stands and the model receives the original rejection message.

Claude Code ignores `retry: true` when the classifier produced [no verdict on the action](/docs/en/errors#auto-mode-cannot-determine-the-safety-of-an-action): its response didn't parse, or a safety check separate from auto mode refused the classifier's own request. For those denials, Claude Code already tells the model in the rejection message whether to retry later or move on.

### Notification

Runs when Claude Code sends notifications. Matches on notification type. Omit the matcher to run hooks for all notification types.

You receive these hook events even with desktop notifications turned off: the `preferredNotifChannel` setting, including `notifications_disabled`, changes only how you're alerted, not whether your hook runs.

| Matcher | When it fires |
| :- | :- |
| `permission_prompt` | Claude needs you to approve a tool use or a sandboxed command's [network request](/docs/en/sandbox-setup#network-isolation), and the prompt has waited about six seconds |
| `idle_prompt` | In a terminal or [background session](/docs/en/agent-view), Claude finished responding about 60 seconds ago and you haven't typed since |
| `auth_success` | Authentication completes |
| `auth_storage_failure` | Your claude.ai sign-in from a terminal session completes, but Claude Code can't save the new credentials to its [credential storage](/docs/en/authentication#credential-management). Fires in place of `auth_success` |
| `elicitation_dialog` | An MCP server opens an elicitation form and you haven't typed for about six seconds |
| `elicitation_url_dialog` | An MCP server asks you to open a browser URL and you haven't typed for about six seconds |
| `elicitation_complete` | An MCP server reports that a [URL-mode elicitation](#elicitation-input) is complete |
| `elicitation_response` | An MCP elicitation response is sent back to the server |
| `agent_needs_input` | A background session starts waiting on your input while [agent view](/docs/en/agent-view) is open in a terminal. Also fires when a terminal session shows you an [agent team teammate's terminal setup question](/docs/en/agent-teams#choose-a-display-mode) or auto mode's notice about [classifier request charges](/docs/en/auto-mode-classifier-billing) and you haven't typed for about six seconds |
| `agent_completed` | A background session finishes or fails. Fires only while [agent view](/docs/en/agent-view) is open in a terminal |
| `quota_auto_resume_fired` | Claude Code continues your task after a claude.ai usage limit paused it: at the reset, or sooner when something you do in Claude Code during the wait, such as adding usage credits, upgrading your plan, or switching models, makes usage available again, with the [model-setting exception](/docs/en/interactive-mode#wait-for-a-usage-limit-to-reset) |
| `quota_auto_resume_stale` | A claude.ai usage limit reset while your computer slept for more than about 30 minutes. Claude Code waits for you to press `Enter` instead of continuing. After a shorter sleep it continues and fires `quota_auto_resume_fired` instead |
| `quota_auto_resume_disabled` | Claude Code ends its wait for a claude.ai usage limit without continuing your task: [`autoContinueAtUsageLimit`](/docs/en/settings-reference#autocontinueatusagelimit) turned off or the reset moved more than 24 hours away during a wait Claude Code started on its own, the continued task kept hitting the limit, or the continuation was blocked before it reached the model. Doesn't fire when you press `Esc` or `Ctrl+C`, or pick **Don't continue automatically** |
| `plugin_notification` | A [mod](/docs/en/plugins/mods/api#show-something-without-starting-a-turn) raises a notification with `$.ui.notify`. The hook's `title` is the mod's name unless the mod set one |

The `quota_auto_resume_fired`, `quota_auto_resume_stale`, and `quota_auto_resume_disabled` types require Claude Code v2.1.234 or later. The `auth_storage_failure` type requires v2.1.288 or later.

In terminal sessions, `permission_prompt` for a sandboxed command's network request requires Claude Code v2.1.246 or later.

`agent_needs_input` for a teammate's terminal setup question requires Claude Code v2.1.248 or later.

> [!NOTE]
>
> The `permission_prompt`, `idle_prompt`, `elicitation_dialog`, and `elicitation_url_dialog` types share their timing with desktop notifications, so in terminal sessions you only see them when you appear to be away from the terminal:
>
> * `permission_prompt` fires once you haven't typed for about six seconds. The timer starts when the permission prompt appears, and each keystroke defers it. To run a hook immediately when Claude asks for permission to use a tool, use [PermissionRequest](#permissionrequest) instead.
> * `idle_prompt` fires about 60 seconds after Claude finishes responding, and only if you haven't typed since and no background agent, such as a background [subagent](/docs/en/sub-agents), is still running. Claude Code doesn't send `idle_prompt` while it waits for a claude.ai usage limit to reset. When the wait ends on its own, one of the `quota_auto_resume_*` types fires instead.
> * `elicitation_dialog` fires for an elicitation form, or `elicitation_url_dialog` for a browser URL request, once you haven't typed for about six seconds.
>
> A permission request or elicitation that arrives while another dialog is on screen keeps the same six-second timing, timed from when the request arrives. Its notification can reach you while the request still waits behind the open dialog.

Claude Code times `permission_prompt` differently in sessions where it sends permission requests to the Agent SDK's [`canUseTool` callback](/docs/en/agent-sdk/user-input), which is how Claude Desktop and the VS Code extension host Claude Code:

* `permission_prompt` fires about six seconds after Claude asks for permission. Claude Code doesn't defer it while you type.
* If you or a [PermissionRequest](#permissionrequest) hook answer sooner, Claude Code doesn't run `permission_prompt`.
* Set [`CLAUDE_CODE_DISABLE_PERMISSION_PROMPT_NOTIFY_HOOKS`](/docs/en/env-vars) to `1` to turn `permission_prompt` off in these sessions.

Before v2.1.233, `permission_prompt` didn't fire in these sessions.

Use separate matchers to run different handlers depending on the notification type. This configuration triggers a permission-specific alert script when Claude needs permission approval and a different notification when Claude has been idle:

```json theme={null}
{
  "hooks": {
    "Notification": [
      {
        "matcher": "permission_prompt",
        "hooks": [
          {
            "type": "command",
            "command": "/path/to/permission-alert.sh"
          }
        ]
      },
      {
        "matcher": "idle_prompt",
        "hooks": [
          {
            "type": "command",
            "command": "/path/to/idle-notification.sh"
          }
        ]
      }
    ]
  }
}
```

#### Notification input

In addition to the [common input fields](#common-input-fields), Notification hooks receive `message` with the notification text, an optional `title`, and `notification_type` indicating which type fired.

```json theme={null}
{
  "session_id": "abc123",
  "transcript_path": "/Users/.../.claude/projects/.../00893aaf-19fa-41d2-8238-13269b9b3ca0.jsonl",
  "cwd": "/Users/...",
  "hook_event_name": "Notification",
  "message": "Claude needs your permission",
  "notification_type": "permission_prompt"
}
```

Notification hooks can't block or modify notifications. Claude Code discards their `systemMessage` and `continue` fields but still emits [`terminalSequence`](#emit-terminal-notifications).

### SubagentStart

Runs when Claude spawns a subagent with the Agent tool, when Claude [resumes a subagent](/docs/en/sub-agents#resume-subagents), and each time an in-process [agent team](/docs/en/agent-teams) teammate handles a new message. Supports matchers to filter by agent type name. For built-in agents, this is the agent name like `general-purpose`, `Explore`, or `Plan`. For [custom subagents](/docs/en/sub-agents), this is the `name` field from the agent's frontmatter, not the filename.

For subagents shipped by a [plugin](/docs/en/plugins/overview), the agent type is the plugin-scoped identifier such as `my-plugin:reviewer`, not the bare frontmatter name. The colon places a plugin-scoped name on the regular-expression path, so anchor the matcher with `^` and `$` for an exact match: `^my-plugin:reviewer$`.

> [!NOTE]
>
> For the built-in [`web-fetch` subagent](/docs/en/tools-reference#web-fetch-subagent), Claude Code runs `SubagentStart` hooks from managed settings only. For a hook set anywhere else, match `WebFetch` in a `PreToolUse` hook instead.

#### SubagentStart input

In addition to the [common input fields](#common-input-fields), SubagentStart hooks receive `agent_id` with the unique identifier for the subagent and `agent_type` with the agent name that the matcher filters on.

```json theme={null}
{
  "session_id": "abc123",
  "transcript_path": "/Users/.../.claude/projects/.../00893aaf-19fa-41d2-8238-13269b9b3ca0.jsonl",
  "cwd": "/Users/...",
  "hook_event_name": "SubagentStart",
  "agent_id": "agent-abc123",
  "agent_type": "Explore"
}
```

SubagentStart hooks can't block subagent creation, but they can inject context into the subagent. In addition to the [JSON output fields](#json-output) available to all hooks, you can return:

| Field | Description |
| :- | :- |
| `additionalContext` | String added to the subagent's context at the start of its conversation, before its first prompt. See [Add context for Claude](#add-context-for-claude) |

```json theme={null}
{
  "hookSpecificOutput": {
    "hookEventName": "SubagentStart",
    "additionalContext": "Follow security guidelines for this task"
  }
}
```

When the hook runs again for the same subagent, Claude Code injects the returned context only when the subagent's context doesn't already hold the copy from an earlier run. After [auto-compaction](/docs/en/sub-agents#auto-compaction) discards that copy, Claude Code injects the next run's context again.

### SubagentStop

Runs when a Claude Code subagent has finished responding. Matches on agent type, same values as SubagentStart.

> [!NOTE]
>
> For the built-in [`web-fetch` subagent](/docs/en/tools-reference#web-fetch-subagent), Claude Code runs `SubagentStop` hooks from managed settings only. For a hook set anywhere else, match `WebFetch` in a `PostToolUse` hook instead.

#### SubagentStop input

In addition to the [common input fields](#common-input-fields), SubagentStop hooks receive `stop_hook_active`, `agent_id`, `agent_type`, `agent_transcript_path`, and `last_assistant_message`. The `transcript_path` is the main session's transcript, while `agent_transcript_path` is the subagent's own transcript stored in a nested `subagents/` folder. The `last_assistant_message` field contains the text content of the subagent's final response.

Claude Code runs internal agents for some of its own features, such as [prompt suggestions](/docs/en/interactive-mode#prompt-suggestions) and [`/btw` side questions](/docs/en/interactive-mode#side-questions-with-%2Fbtw), and SubagentStop fires when one of those finishes too. For those events, `agent_type` is the agent name the session itself runs as, such as one set with [`--agent`](/docs/en/cli-reference#cli-flags) or the [`agent` setting](/docs/en/settings-reference#agent), and an empty string when the session runs without one.

A `matcher` that names agent types doesn't match an empty `agent_type`. A hook whose matcher is omitted, `""`, or `"*"`, or is a regular expression that matches an empty string, runs for events with an empty `agent_type` too.

On Claude Code v2.1.271 or later, a subagent that runs with the [`SubagentHandback`](/docs/en/tools-reference) tool delivers its report through that tool before it stops. The `last_assistant_message` field then holds the subagent's closing text, if any, which is not the delivered report. The report is that call's `message` input, which a `PreToolUse` or `PostToolUse` hook matched on `SubagentHandback` receives as `tool_input.message`.

SubagentStop hooks also receive the `background_tasks` and `session_crons` arrays described under [Stop input](#stop-input). Both arrays are scoped to the parent session, not the subagent.

```json theme={null}
{
  "session_id": "abc123",
  "transcript_path": "~/.claude/projects/.../abc123.jsonl",
  "cwd": "/Users/...",
  "permission_mode": "default",
  "hook_event_name": "SubagentStop",
  "stop_hook_active": false,
  "agent_id": "def456",
  "agent_type": "Explore",
  "agent_transcript_path": "~/.claude/projects/.../abc123/subagents/agent-def456.jsonl",
  "last_assistant_message": "Analysis complete. Found 3 potential issues...",
  "background_tasks": [],
  "session_crons": []
}
```

To keep the subagent running, return `decision: "block"` with a `reason` field, or return a `hookSpecificOutput.additionalContext` field, as for [Stop hooks](#stop-decision-control). The subagent receives that text. In the `hookSpecificOutput` object, also set the `hookEventName` field to `"SubagentStop"`.

To add context to the parent session after a foreground subagent returns, use a [`PostToolUse`](#posttooluse) hook on the `Agent` tool.

### TaskCreated

Runs when a task is being created via the [`TaskCreate` tool](/docs/en/tools-reference#task-tool-availability). Use this to enforce naming conventions, require task descriptions, or prevent certain tasks from being created.

TaskCreated hooks don't support matchers and fire on every occurrence.

#### TaskCreated input

In addition to the [common input fields](#common-input-fields), TaskCreated hooks receive `task_id`, `task_subject`, and optionally `task_description`, `teammate_name`, and `team_name`.

```json theme={null}
{
  "session_id": "abc123",
  "transcript_path": "/Users/.../.claude/projects/.../00893aaf-19fa-41d2-8238-13269b9b3ca0.jsonl",
  "cwd": "/Users/...",
  "hook_event_name": "TaskCreated",
  "task_id": "1",
  "task_subject": "Implement user authentication",
  "task_description": "Add login and signup endpoints",
  "teammate_name": "implementer",
  "team_name": "session-a1b2c3d4"
}
```

| Field | Description |
| :- | :- |
| `task_id` | Identifier of the task being created |
| `task_subject` | Title of the task |
| `task_description` | Detailed description of the task. May be absent |
| `teammate_name` | Name of the teammate creating the task. May be absent |
| `team_name` | Deprecated. Session-derived team name; will be removed in a future release |
| `agent_id` | On this event, the [common input field](#common-input-fields) identifies the subagent or [in-process teammate](/docs/en/agent-teams#choose-a-display-mode) creating the task. May be absent. Requires Claude Code v2.1.290 or later |

#### TaskCreated decision control

A TaskCreated hook can block the creation with exit code 2 or with a JSON decision. Either way, Claude Code deletes the task and returns your message to Claude as the tool's error. Claude Code ignores `continue: false` from this event and Claude keeps working.

* **Exit code 2**: Claude Code returns the stderr text as the message.
* **JSON `{"decision": "block", "reason": "..."}`**: Claude Code returns `reason` as the message.

This example blocks tasks whose subjects don't follow the required format:

```bash theme={null}
#!/bin/bash
INPUT=$(cat)
TASK_SUBJECT=$(echo "$INPUT" | jq -r '.task_subject')

if [[ ! "$TASK_SUBJECT" =~ ^\[TICKET-[0-9]+\] ]]; then
  echo "Task subject must start with a ticket number, e.g. '[TICKET-123] Add feature'" >&2
  exit 2
fi

exit 0
```

### TaskCompleted

Runs when a task is being marked as completed. This fires in two situations: when any agent explicitly marks a task as completed through the TaskUpdate tool, or when an [agent team](/docs/en/agent-teams) teammate finishes its turn with in-progress tasks. Use this to enforce completion criteria like passing tests or lint checks before a task can close.

TaskCompleted hooks don't support matchers and fire on every occurrence.

#### TaskCompleted input

In addition to the [common input fields](#common-input-fields), TaskCompleted hooks receive `task_id`, `task_subject`, and optionally `task_description`, `teammate_name`, and `team_name`.

```json theme={null}
{
  "session_id": "abc123",
  "transcript_path": "/Users/.../.claude/projects/.../00893aaf-19fa-41d2-8238-13269b9b3ca0.jsonl",
  "cwd": "/Users/...",
  "permission_mode": "default",
  "hook_event_name": "TaskCompleted",
  "task_id": "1",
  "task_subject": "Implement user authentication",
  "task_description": "Add login and signup endpoints",
  "teammate_name": "implementer",
  "team_name": "session-a1b2c3d4"
}
```

| Field | Description |
| :- | :- |
| `task_id` | Identifier of the task being completed |
| `task_subject` | Title of the task |
| `task_description` | Detailed description of the task. May be absent |
| `teammate_name` | Name of the teammate completing the task. May be absent |
| `team_name` | Deprecated. Session-derived team name; will be removed in a future release |
| `agent_id` | On this event, the [common input field](#common-input-fields) identifies the subagent or [in-process teammate](/docs/en/agent-teams#choose-a-display-mode) completing the task. May be absent. Requires Claude Code v2.1.290 or later |

#### TaskCompleted decision control

With a TaskCompleted hook, you can keep the task open or let a teammate go idle:

* **Exit code 2**: the task is not marked as completed and the stderr message is fed back to the model as feedback.
* **JSON `{"decision": "block", "reason": "..."}`**: the task stays open. Claude receives `reason` and keeps working.
* **JSON `{"continue": false, "stopReason": "..."}`**: at the end of a teammate's turn, the teammate goes idle with the task still in progress, even if another of your TaskCompleted hooks blocks. The `stopReason` appears in the teammate's transcript. On a `TaskUpdate` call, Claude Code ignores `continue: false`.

This example runs tests and blocks task completion if they fail:

```bash theme={null}
#!/bin/bash
INPUT=$(cat)
TASK_SUBJECT=$(echo "$INPUT" | jq -r '.task_subject')

# Run the test suite
if ! npm test 2>&1; then
  echo "Tests not passing. Fix failing tests before completing: $TASK_SUBJECT" >&2
  exit 2
fi

exit 0
```

### Stop

Runs when the main Claude Code agent has finished responding. `Stop` doesn't run after an interrupt or an API error. For those cases, use [Interrupt](#interrupt) and [StopFailure](#stopfailure).

> [!TIP]
>
> The [`/goal`](/docs/en/goal) command is a built-in shortcut for a session-scoped prompt-based Stop hook. Use it when you want Claude to keep working toward a condition without writing hook configuration.

#### Stop input

In addition to the [common input fields](#common-input-fields), Stop hooks receive `stop_hook_active`, `last_assistant_message`, `background_tasks`, and `session_crons`. The `stop_hook_active` field is `true` when Claude Code is already continuing as a result of a stop hook. Check this value or process the transcript to avoid blocking on a condition that will never resolve.

Claude Code applies an 8-consecutive-continuation cap: after stop hooks have continued the turn eight times in a row, Claude Code overrides the next block and ends the turn. The count of consecutive continuations resets each time Claude calls a tool. To raise the cap, set [`CLAUDE_CODE_STOP_HOOK_BLOCK_CAP`](/docs/en/env-vars).

The `last_assistant_message` field contains the text content of Claude's final response, so hooks can access it without parsing the transcript file. For hooks that act on the just-completed turn, such as read-aloud or notification hooks, use this field rather than reading `transcript_path`: the transcript file isn't guaranteed to include the final message at Stop time on all versions.

The `background_tasks` and `session_crons` arrays let hooks distinguish "session is done" from "session is paused waiting for background work to wake it back up". Both arrays are present when the task registry is reachable and are empty when nothing is in flight or scheduled.

Each entry in `background_tasks` describes one in-flight task and uses these fields:

| Field | Description |
| :- | :- |
| `id` | Task identifier |
| `type` | Friendly task-type label such as `shell`, `subagent`, `monitor`, `workflow`, `teammate`, `cloud session`, or `MCP task`. Falls back to the raw discriminant for unrecognized types |
| `status` | Current task status |
| `description` | Free-text description, capped at 1000 characters with an in-string `… [+N chars]` marker when clipped |
| `command` | Shell command line, capped at 1000 characters. Present only for `shell` tasks and `monitor` tasks that run a command |
| `agent_type` | Subagent type name. Present only for `subagent` tasks |
| `server` | MCP server name. Present only for `monitor` and `MCP task` tasks |
| `tool` | MCP tool name. Present only for `monitor` and `MCP task` tasks |
| `name` | Workflow name. Present only for `workflow` tasks |

Each entry in `session_crons` describes one session-scoped scheduled wakeup, sourced from `CronCreate`, `ScheduleWakeup`, and `/loop`:

| Field | Description |
| :- | :- |
| `id` | Cron task identifier |
| `schedule` | Cron expression, for example `0 9 * * 1-5` |
| `recurring` | `false` for one-shot wakeups whose schedule encodes a single fire time, `true` for tasks that re-fire on every match |
| `prompt` | Prompt submitted when the cron fires, capped at 1000 characters with the same `… [+N chars]` marker |

This example shows a Stop input with one in-flight shell task and one recurring cron:

```json theme={null}
{
  "session_id": "abc123",
  "transcript_path": "~/.claude/projects/.../00893aaf-19fa-41d2-8238-13269b9b3ca0.jsonl",
  "cwd": "/Users/...",
  "permission_mode": "default",
  "hook_event_name": "Stop",
  "stop_hook_active": true,
  "last_assistant_message": "I've completed the refactoring. Here's a summary...",
  "background_tasks": [
    {
      "id": "task-001",
      "type": "shell",
      "status": "running",
      "description": "tail logs",
      "command": "tail -f /var/log/syslog"
    }
  ],
  "session_crons": [
    {
      "id": "cron-001",
      "schedule": "0 9 * * 1-5",
      "recurring": true,
      "prompt": "check the build"
    }
  ]
}
```

#### Stop decision control

`Stop` and `SubagentStop` hooks can control whether Claude continues. In addition to the [JSON output fields](#json-output) available to all hooks, your hook script can return these event-specific fields:

| Field | Description |
| :- | :- |
| `decision` | `"block"` prevents Claude from stopping. Omit to allow Claude to stop |
| `reason` | Tells Claude why it should continue |
| `hookSpecificOutput.additionalContext` | Non-error feedback for Claude. The conversation continues so Claude can act on it |

A hook that blocks by exiting 2 routes the same way as `reason`: Claude receives the stderr message as the explanation for why it should continue.

```json theme={null}
{
  "decision": "block",
  "reason": "The tests still fail. Fix them before you stop."
}
```

To give Claude one more instruction before it stops, such as running the tests, return the instruction in the `additionalContext` field. Claude keeps working and receives your text.

When your `Stop` hook returns the following JSON, you see `Stop hook says: Please run the test suite before finishing` in the terminal transcript:

```json theme={null}
{
  "hookSpecificOutput": {
    "hookEventName": "Stop",
    "additionalContext": "Please run the test suite before finishing"
  }
}
```

When Claude returns [structured output](/docs/en/headless#get-structured-output) that matches your JSON schema, your `Stop` hook runs. The turn can end even if the hook blocks or returns `additionalContext`.

### StopFailure

Runs instead of [Stop](#stop) when the turn ends due to an API error. Claude Code ignores the hook's output and exit code, apart from [`terminalSequence`](#emit-terminal-notifications). Use this to log failures, send alerts, or take recovery actions.

#### StopFailure input

In addition to the [common input fields](#common-input-fields), StopFailure hooks receive `error`, optional `error_details`, and optional `last_assistant_message`. The `error` field identifies the error type and is used for matcher filtering.

| Field | Description |
| :- | :- |
| `error` | Error type: `rate_limit`, `authentication_failed`, `oauth_org_not_allowed`, `account_on_hold`, `billing_error`, `invalid_request`, `model_not_found`, `server_error`, `max_output_tokens`, `cloud_credential_error`, or `unknown`. For an HTTP `529` overloaded response, the value is `server_error` |
| `error_details` | Additional details about the error, when available |
| `last_assistant_message` | The rendered error text shown in the conversation. Unlike `Stop` and `SubagentStop`, where this field holds Claude's conversational output, for `StopFailure` it contains the API error string itself, such as `"API Error: Rate limit reached"` |

```json theme={null}
{
  "session_id": "abc123",
  "transcript_path": "/Users/.../.claude/projects/.../00893aaf-19fa-41d2-8238-13269b9b3ca0.jsonl",
  "cwd": "/Users/...",
  "hook_event_name": "StopFailure",
  "error": "rate_limit",
  "error_details": "429 Too Many Requests",
  "last_assistant_message": "API Error: Rate limit reached"
}
```

StopFailure hooks have no decision control.

### Interrupt

Runs when an interrupt ends Claude's turn in the main conversation, such as when you press `Esc`. Use it to log an interrupted turn or clean up after one. Apart from [`terminalSequence`](#emit-terminal-notifications), Claude Code ignores the hook's output and exit code.

Requires Claude Code v2.1.335 or later.

This entry in `.claude/settings.json` uses [jq](https://jqlang.org/) to log interrupts whose [source](#interrupt-input) is `user`:

```json theme={null}
{
  "hooks": {
    "Interrupt": [
      {
        "matcher": "user",
        "hooks": [
          { "type": "command", "command": "jq -c '{source, reason}' >> ~/claude-interrupts.log" }
        ]
      }
    ]
  }
}
```

To test the hook, press `Esc` while Claude is responding. The hook appends `{"source":"user","reason":"stop"}` to `~/claude-interrupts.log`. To log the other sources too, remove `matcher`.

You can send your next prompt while the hook runs. Its default [`timeout`](#timeouts) is 30 seconds. The hook doesn't run while Claude Code is exiting, or when you interrupt the turn by [sending queued messages](/docs/en/interactive-mode#when-claude-code-sends-what-you-queued) with `Ctrl+Enter`.

#### Interrupt input

In addition to the [common input fields](#common-input-fields), Interrupt hooks receive `source`, `reason`, and optional `via`. To filter, set `matcher` to a `source` value.

| Field | Value | When |
| :- | :- | :- |
| `source` | `user` | A person stops the turn, or the request doesn't say who sent it, such as an Agent SDK `interrupt()` call |
| `source` | `session` | Claude in another session stops the turn |
| `source` | `system` | A hook, plugin, permission check, or service stops the turn, such as a [PermissionRequest hook](#permissionrequest-decision-control) that sets `interrupt` to `true` |
| `reason` | `stop` | `Esc`, `Ctrl+C`, or a stop request arrives while Claude works |
| `reason` | `permission_denied` | A denial ends the turn, including `Esc` at a permission prompt |
| `reason` | `rewind` | You rewind to an earlier message or edit your prompt after Claude declines it |
| `reason` | `other` | Anything else stops the turn |
| `via` | `terminal` | The interrupt comes from the session's own terminal |
| `via` | `client` | The interrupt is a request from an app or service, such as an Agent SDK program |

This example shows the input after you press `Esc` while Claude is responding:

```json theme={null}
{
  "session_id": "abc123",
  "transcript_path": "/Users/.../.claude/projects/.../00893aaf-19fa-41d2-8238-13269b9b3ca0.jsonl",
  "cwd": "/Users/...",
  "permission_mode": "default",
  "hook_event_name": "Interrupt",
  "source": "user",
  "reason": "stop",
  "via": "terminal"
}
```

### TeammateIdle

Runs when an [agent team](/docs/en/agent-teams) teammate is about to go idle after finishing its turn. Use this to enforce quality gates before a teammate stops working, such as requiring passing lint checks or verifying that output files exist.

TeammateIdle hooks don't support matchers and fire on every occurrence.

#### TeammateIdle input

In addition to the [common input fields](#common-input-fields), TeammateIdle hooks receive `teammate_name` and `team_name`.

```json theme={null}
{
  "session_id": "abc123",
  "transcript_path": "/Users/.../.claude/projects/.../00893aaf-19fa-41d2-8238-13269b9b3ca0.jsonl",
  "cwd": "/Users/...",
  "permission_mode": "default",
  "hook_event_name": "TeammateIdle",
  "teammate_name": "researcher",
  "team_name": "session-a1b2c3d4"
}
```

| Field | Description |
| :- | :- |
| `teammate_name` | Name of the teammate that is about to go idle |
| `team_name` | Deprecated. Session-derived team name; will be removed in a future release |
| `agent_id` | On this event, the [common input field](#common-input-fields) identifies the [in-process teammate](/docs/en/agent-teams#choose-a-display-mode) that is about to go idle. May be absent. Requires Claude Code v2.1.290 or later |

#### TeammateIdle decision control

With a TeammateIdle hook, you can keep the teammate working or let it go idle:

* **Exit code 2**: the teammate receives the stderr message as feedback and continues working.
* **JSON `{"decision": "block", "reason": "..."}`**: the teammate receives `reason` and continues working.
* **JSON `{"continue": false, "stopReason": "..."}`**: the teammate [goes idle](/docs/en/agent-teams#start-your-first-agent-team) even if another of your TeammateIdle hooks blocks. The `stopReason` appears in the teammate's transcript.

This example checks that a build artifact exists before allowing a teammate to go idle:

```bash theme={null}
#!/bin/bash

if [ ! -f "./dist/output.js" ]; then
  echo "Build artifact missing. Run the build before stopping." >&2
  exit 2
fi

exit 0
```

### ConfigChange

Runs when a configuration file changes during a session. Use this to audit settings changes or [block the reload that follows](#configchange-decision-control).

The matcher filters on the configuration source:

| Matcher | When it fires |
| :- | :- |
| `user_settings` | `~/.claude/settings.json` changes |
| `project_settings` | `.claude/settings.json` changes |
| `local_settings` | `.claude/settings.local.json` changes |
| `policy_settings` | `managed-settings.json` or a file in `managed-settings.d/` changes |
| `skills` | A Markdown file in your user or project `.claude/skills/`, `.claude/commands/`, or `.claude/agents/` folder changes |

Changes such as these take effect without running the hooks:

* Rules and settings you save with **Yes, and don't ask again**, `/permissions`, or `/model`, in the session you saved them from. If another open session loads the same file, the hooks run there.
* Updates to [server-managed settings](/docs/en/server-managed-settings), macOS managed preferences, or Windows registry policy
* On WSL with [`wslInheritsWindowsSettings`](/docs/en/settings-reference#wslinheritswindowssettings), a changed Windows-side managed settings file, which Claude Code picks up on its policy poll

This example logs configuration changes for security auditing:

```json theme={null}
{
  "hooks": {
    "ConfigChange": [
      {
        "hooks": [
          {
            "type": "command",
            "command": "${CLAUDE_PROJECT_DIR}/.claude/hooks/audit-config-change.sh",
            "args": []
          }
        ]
      }
    ]
  }
}
```

#### ConfigChange input

In addition to the [common input fields](#common-input-fields), ConfigChange hooks receive `source` and optionally `file_path`. The `source` field indicates which configuration type changed, and `file_path` provides the path to the specific file that was modified.

```json theme={null}
{
  "session_id": "abc123",
  "transcript_path": "/Users/.../.claude/projects/.../00893aaf-19fa-41d2-8238-13269b9b3ca0.jsonl",
  "cwd": "/Users/...",
  "hook_event_name": "ConfigChange",
  "source": "project_settings",
  "file_path": "/Users/.../my-project/.claude/settings.json"
}
```

When several skill, command, or agent files change together, such as when you switch Git branches, your hook can run once for all of them. The `file_path` field then names one of the files or the folder that contains them.

#### ConfigChange decision control

To block the [settings](/docs/en/settings#when-edits-take-effect) or [skill](/docs/en/skills#live-change-detection) reload that follows a change, have your `ConfigChange` hook exit with code 2 or return `"decision": "block"`. To discard a settings change, undo it on disk and restart each running session.

The following table describes the top-level JSON output fields for blocking a reload:

| Field | Description |
| :- | :- |
| `decision` | `"block"` skips the reload. Omit to allow it |
| `reason` | Accepted but never shown |

```json theme={null}
{
  "decision": "block",
  "reason": "Configuration changes to project settings require admin approval"
}
```

`policy_settings` changes can't be blocked. Hooks still fire for `policy_settings` sources when a managed settings file on the machine changes, so you can use them to log those edits, but any blocking decision is ignored. This ensures enterprise-managed settings always take effect. Claude Code doesn't run `ConfigChange` hooks when [server-managed settings](/docs/en/server-managed-settings) arrive or refresh.

Claude Code acts on the blocking decision from a ConfigChange hook's JSON output and discards `systemMessage` and `continue`. A blocked change surfaces no message to you or to Claude, whether you block with `reason` or with stderr on exit 2. Claude Code only writes a line to the debug log.

### CwdChanged

Runs when a shell command in the main conversation changes the working directory, for example when Claude executes a `cd` command. Use this to react to directory changes: reload environment variables, activate project-specific toolchains, or run setup scripts automatically. Pairs with [FileChanged](#filechanged) for tools like [direnv](https://direnv.net/) that manage per-directory environment.

CwdChanged hooks have access to [`CLAUDE_ENV_FILE`](#persist-environment-variables). If your hook writes variables to that file, they persist into subsequent Bash commands until the next CwdChanged event, when Claude Code clears them.

CwdChanged doesn't support matchers and fires on every occurrence.

#### CwdChanged input

In addition to the [common input fields](#common-input-fields), CwdChanged hooks receive `old_cwd` and `new_cwd`.

```json theme={null}
{
  "session_id": "abc123",
  "transcript_path": "/Users/.../.claude/projects/.../transcript.jsonl",
  "cwd": "/Users/my-project/src",
  "hook_event_name": "CwdChanged",
  "old_cwd": "/Users/my-project",
  "new_cwd": "/Users/my-project/src"
}
```

#### CwdChanged output

In addition to the [JSON output fields](#json-output) available to all hooks, CwdChanged hooks can return `watchPaths` to dynamically set which file paths [FileChanged](#filechanged) watches:

| Field | Description |
| :- | :- |
| `watchPaths` | Array of absolute paths. Replaces the current dynamic watch list. Paths from your `matcher` configuration are always watched. Returning an empty array clears the dynamic list, which is typical when entering a new directory |

CwdChanged hooks have no decision control. They can't block the directory change.

Claude Code reads `watchPaths` and `systemMessage` from their JSON output and discards `continue`. In interactive sessions, it shows the `systemMessage` as a brief terminal notification. The message doesn't reach the SDK message stream.

### DirectoryAdded

Runs after you add a working directory mid-session with the `/add-dir` command, or after an SDK client adds one with the `register_repo_root` control request. Use this to prepare a newly added repository, for example by installing its dependencies.

Claude Code doesn't fire this event when:

* You pass a directory with the `--add-dir` startup flag; [SessionStart](#sessionstart) covers those directories
* You add a directory on the `/permissions` Workspace tab
* You add a directory that is already a working directory or inside one

Claude Code fires DirectoryAdded after refreshing sandbox and permission state, so sandboxed tools already see the new directory when your hook runs. Hook commands themselves run unsandboxed.

Claude Code doesn't wait for the hook: the add completes immediately, and the hook runs in the background with the 600-second default timeout.

The matcher filters on how the directory was added:

| Matcher | When it fires |
| :- | :- |
| `slash_command` | You add a directory with `/add-dir` |
| `register_repo_root` | An SDK client adds a directory with the `register_repo_root` control request |

#### DirectoryAdded input

In addition to the [common input fields](#common-input-fields), DirectoryAdded hooks receive `directory` and `source`.

| Field | Description |
| :- | :- |
| `directory` | Absolute path of the directory that was added |
| `source` | How the directory was added, `"slash_command"` for `/add-dir` or `"register_repo_root"` for the SDK control request |

```json theme={null}
{
  "session_id": "abc123",
  "transcript_path": "/Users/.../.claude/projects/.../transcript.jsonl",
  "cwd": "/Users/my-project",
  "hook_event_name": "DirectoryAdded",
  "directory": "/Users/my-other-repo",
  "source": "slash_command"
}
```

DirectoryAdded hooks have no decision control. They can't block the add, which has already completed when the hook runs. Claude Code discards the `continue` field from their JSON output and surfaces the rest differently per source:

* `slash_command`: if a hook returns a `systemMessage` value or fails, Claude reads that value and the failure count, then replies without waiting for your next prompt. You see only the reply. Full failure output goes to the debug log
* `register_repo_root`: Claude Code writes `systemMessage` output and failure output to the debug log only

### FileChanged

Runs when a watched file changes on disk. Claude Code detects changes with a filesystem watcher, not by inspecting tool calls, so it runs the hook no matter what changed the file: an `Edit` or `Write` tool call, a script Claude runs with `Bash`, or a process outside Claude Code entirely. A common use is reloading environment variables when project configuration files change.

The `matcher` for this event serves two roles:

* **Build the watch list**: the value is split on `|` and each segment is registered as a literal filename in the working directory, so `".envrc|.env"` watches exactly those two files. Regex patterns are not useful here: a value like `^\.env` would watch a file literally named `^\.env`.
* **Filter which hooks run**: when a watched file changes, the same value filters which hook groups run using the standard [matcher rules](#matcher-patterns) against the changed file's basename.

This example normalizes line endings in `data.csv` after any change, including a `Bash` command or an external script rewriting the file:

```json theme={null}
{
  "hooks": {
    "FileChanged": [
      {
        "matcher": "data.csv",
        "hooks": [
          {
            "type": "command",
            "command": "/path/to/normalize-line-endings.sh"
          }
        ]
      }
    ]
  }
}
```

The hook reads the changed file's absolute path from the `file_path` field of the [JSON input](#filechanged-input) on stdin. Its `grep` guard tests for the same thing `perl` removes, a CR at the end of a line, so the run after a normalization exits without touching the file. A looser guard loops forever, because `perl -i` rewrites the file even when it substitutes nothing and Claude Code runs the hook again after every rewrite. Save this script at `/path/to/normalize-line-endings.sh` and make it executable:

```bash theme={null}
#!/bin/bash
FILE=$(jq -r .file_path)
if grep -q $'\r$' "$FILE"; then
  perl -pi -e 's/\r$//' "$FILE"
fi
```

To confirm the hook works, ask Claude to append a CRLF line to `data.csv` with a `Bash` command. Claude Code runs the hook and the file ends up with LF endings.

To watch files you can't name up front, return [`watchPaths`](#filechanged-output) from a hook to update the watch list dynamically. Claude Code starts the watcher only when something names a file to watch, so seed the list with a FileChanged group whose matcher names at least one file, or with a [SessionStart](#sessionstart-decision-control) or [CwdChanged](#cwdchanged) hook that returns `watchPaths`. The matcher still filters which hook groups run when a watched file changes, so give the group that handles dynamic paths an omitted matcher, which matches every watched file and adds nothing to the watch list. A `"*"` matcher also matches every file, but Claude Code registers it in the watch list like any other value, as a literal file named `*`.

FileChanged hooks have access to [`CLAUDE_ENV_FILE`](#persist-environment-variables). Variables written to that file persist into subsequent Bash commands until the next [CwdChanged](#cwdchanged) event, when Claude Code clears them.

#### FileChanged input

In addition to the [common input fields](#common-input-fields), FileChanged hooks receive `file_path` and `event`.

| Field | Description |
| :- | :- |
| `file_path` | Absolute path to the file that changed |
| `event` | What happened: `"change"` for a modified file, `"add"` for a created file, or `"unlink"` for a deleted file |

```json theme={null}
{
  "session_id": "abc123",
  "transcript_path": "/Users/.../.claude/projects/.../transcript.jsonl",
  "cwd": "/Users/my-project",
  "hook_event_name": "FileChanged",
  "file_path": "/Users/my-project/.envrc",
  "event": "change"
}
```

#### FileChanged output

In addition to the [JSON output fields](#json-output) available to all hooks, FileChanged hooks can return `watchPaths` to dynamically update which file paths are watched:

| Field | Description |
| :- | :- |
| `watchPaths` | Array of absolute paths. Replaces the current dynamic watch list. Paths from your `matcher` configuration are always watched. Use this when your hook script discovers additional files to watch based on the changed file |

FileChanged hooks have no decision control. They can't block the file change from occurring.

Claude Code reads `watchPaths` and `systemMessage` from their JSON output and discards `continue`. In interactive sessions, it shows the `systemMessage` as a brief terminal notification. The message doesn't reach the SDK message stream.

### WorktreeCreate

Runs when Claude Code creates a worktree in cases such as these:

* You start a session with `claude --worktree`
* Claude creates a worktree during a session and switches into it with the [`EnterWorktree`](/docs/en/tools-reference#enterworktree-tool-behavior) tool
* A [subagent uses `isolation: "worktree"`](/docs/en/worktrees#isolate-subagents-with-worktrees)
* A [workflow](/docs/en/workflows#migrate-many-files-in-parallel) runs an agent in its own worktree
* Claude Code isolates a [background session](/docs/en/agent-view#how-file-edits-are-isolated) in its own worktree
* [`claude remote-control`](/docs/en/remote-control#start-a-remote-control-session) in `worktree` mode starts a session in its own worktree

A WorktreeCreate hook doesn't run for a worktree Claude adds through Bash, and a plugin's hook doesn't run for the one created when you launch with `--worktree` and [`--tmux`](/docs/en/cli-reference#cli-flags):

* **`git worktree add` through Bash**: to inspect or block that command, add a [`PreToolUse`](#pretooluse) hook with the `Bash` matcher.
* **`--worktree` with `--tmux`**: Claude Code creates the worktree before it loads plugins, so a WorktreeCreate hook from a plugin doesn't run. To have your hook run with both flags, define it in a [settings file](#configuration) instead. Before v2.1.300, a plugin's WorktreeCreate hook didn't run with `--worktree` alone either.

By default Claude Code creates the isolated working copy with `git worktree`. Configuring a WorktreeCreate hook replaces that default git behavior, letting you use a different version control system like SVN, Perforce, or Mercurial.

Because the hook replaces the default behavior, the CLI doesn't process [`.worktreeinclude`](/docs/en/worktrees#copy-gitignored-files-into-worktrees). If you need to copy local configuration files like `.env` into the new worktree, do it inside your hook script.

The hook must return the path to the created worktree directory. Claude Code uses this path as the working directory for the isolated session. See [WorktreeCreate output](#worktreecreate-output) for how each hook type returns the path.

Claude Code acts on the hook's success and the returned path, and discards `systemMessage` and `continue`.

This example creates an SVN working copy and prints the path for Claude Code to use. Replace the repository URL with your own:

```json theme={null}
{
  "hooks": {
    "WorktreeCreate": [
      {
        "hooks": [
          {
            "type": "command",
            "command": "bash -c 'NAME=$(jq -r .name); DIR=\"$HOME/.claude/worktrees/$NAME\"; svn checkout https://svn.example.com/repo/trunk \"$DIR\" >&2 && echo \"$DIR\"'"
          }
        ]
      }
    ]
  }
}
```

The hook reads the worktree `name` from the JSON input on stdin, checks out a fresh copy into a new directory, and prints the directory path. The `echo` on the last line is what Claude Code reads as the worktree path. Redirect any other output to stderr so it doesn't interfere with the path.

#### WorktreeCreate input

In addition to the [common input fields](#common-input-fields), WorktreeCreate hooks receive the `name` field. This is a slug identifier for the new worktree, either specified by the user or auto-generated, for example `bold-oak-a3f2`.

```json theme={null}
{
  "session_id": "abc123",
  "transcript_path": "/Users/.../.claude/projects/.../00893aaf-19fa-41d2-8238-13269b9b3ca0.jsonl",
  "cwd": "/Users/...",
  "hook_event_name": "WorktreeCreate",
  "name": "feature-auth"
}
```

#### WorktreeCreate output

WorktreeCreate hooks don't use the standard allow/block decision model. Instead, the hook's success or failure determines the outcome. The hook must return the path to the created worktree directory:

* **Command hooks** (`type: "command"`): print the path as the last non-empty line of stdout. Claude Code strips ANSI escape codes before reading that line, so shell startup banners printed before your `echo` are ignored. Redirect any other hook output to stderr.
* **HTTP hooks** (`type: "http"`): return `{ "hookSpecificOutput": { "hookEventName": "WorktreeCreate", "worktreePath": "/absolute/path" } }` in the response body.

If the hook fails or produces no path, worktree creation fails with an error. Claude Code resolves a relative path against the directory the hook ran in, collapsing any `.` or `..` segments in it. If the resulting path isn't a directory Claude Code can enter, the session prints an error naming the path and exits with code 1.

Claude Code refuses an absolute path that contains `.` or `..` segments, and any path that passes through a symlink below the repository root. The error names the rejected component. A symlink committed to the repository could redirect the worktree outside it. Return a normalized path that doesn't pass through a symlink inside the repository.

### WorktreeRemove

Runs when Claude Code cleans up a worktree that your [`WorktreeCreate`](#worktreecreate) hook created. The event fires when:

* You exit an interactive [worktree session](/docs/en/worktrees#start-claude-in-a-worktree) and choose to remove the worktree when Claude Code prompts you
* You exit an interactive worktree session you haven't [named](/docs/en/sessions#name-your-sessions), Claude Code finds no changed or untracked files, and it removes the worktree without prompting you
* You delete a [background session](/docs/en/agent-view#what-deleting-a-session-removes) that runs in the worktree
* You ask Claude to exit and remove the worktree during a session, and Claude removes it with the [`ExitWorktree`](/docs/en/tools-reference) tool
* A session that [`claude remote-control`](/docs/en/remote-control#start-a-remote-control-session) started in `worktree` mode ends without crashing, and Claude Code finds no changed or untracked files and no new commits in its worktree
* `claude remote-control` shuts down while sessions it started in `worktree` mode are still running, and Claude Code finds no changed or untracked files and no new commits in their worktrees

When a subagent or a workflow agent finishes, Claude Code keeps the worktree your WorktreeCreate hook made for it and doesn't run your WorktreeRemove hook. Remove those worktrees yourself when the work is done.

When `claude remote-control` cleans up a worktree, expect your hook to run without a prompt. If you ask Claude to remove a hook-created worktree, expect `ExitWorktree` to refuse unless Claude passes [`discard_changes: true`](/docs/en/agent-sdk/typescript#exitworktree).

> [!WARNING]
>
> Before your hook deletes the directory, have it check for uncommitted work and for a disk mounted inside. Claude Code looks for changes with git, so if the worktree isn't in a git checkout, it doesn't see your uncommitted work. `rm -rf` also deletes the files on a mounted disk.

For git-based worktrees, Claude Code handles cleanup automatically with `git worktree remove`. If you configured a WorktreeCreate hook, pair it with a WorktreeRemove hook to control cleanup:

* **No WorktreeRemove hook**: Claude Code falls back to git for a removal at exit or through `ExitWorktree`, and keeps the worktree when `claude remote-control` cleans up:
  * **You exit a worktree session, or Claude calls `ExitWorktree`**: Claude Code removes the path your WorktreeCreate hook returned as `git worktree remove --force` would, so a worktree git recognizes is removed. A worktree git doesn't recognize, for example one your hook created with a non-git version control system, stays on disk.
  * **`claude remote-control` cleans up a session's worktree**: the worktree stays on disk, and the terminal running `claude remote-control` shows `worktree removal failed, kept: <path>`.
  * **You delete a background session**: see [What deleting a session removes](/docs/en/agent-view#what-deleting-a-session-removes).
* **Hook exits 0**: if the worktree's directory is still there, remove it yourself, because Claude Code doesn't fall back to git.
* **Hook exits non-zero**: the removal fails if the directory at `worktree_path` still exists afterward, and the worktree stays on disk with no git fallback. A hook that deleted the directory before exiting non-zero counts as removed. For how the failure is reported, see [WorktreeRemove input](#worktreeremove-input).

Claude Code never deletes a branch belonging to a hook-created worktree, because it only knows the path your WorktreeCreate hook returned. If your WorktreeCreate hook creates a branch, delete it in your WorktreeRemove hook. Claude Code discards a WorktreeRemove hook's [JSON output fields](#json-output), such as `systemMessage` and `continue`.

For a background-session delete, Claude Code verifies the stored worktree path before running the hook, refusing a path that is a symlink or passes through one below the repository root. On that route, the hook runs for a worktree that still contains files only when you confirm the delete in [agent view](/docs/en/agent-view#what-deleting-a-session-removes). For such a worktree, [`claude rm`](/docs/en/agent-view#manage-sessions-from-the-shell) keeps the session and worktree instead.

#### WorktreeRemove input

In addition to the [common input fields](#common-input-fields), WorktreeRemove hooks receive the `worktree_path` field, which is the absolute path to the worktree being removed.

```json theme={null}
{
  "session_id": "abc123",
  "transcript_path": "/Users/.../.claude/projects/.../00893aaf-19fa-41d2-8238-13269b9b3ca0.jsonl",
  "cwd": "/Users/...",
  "hook_event_name": "WorktreeRemove",
  "worktree_path": "/Users/.../my-project/.claude/worktrees/feature-auth"
}
```

When a hook exits non-zero and the directory at `worktree_path` still exists afterward, the removal fails:

* If you were deleting a background session, the session stays too. The refusal message in [agent view](/docs/en/agent-view#what-deleting-a-session-removes) reports how the hook ended, such as `exited 1`, quotes the start of its stderr, and says whether deleting the session again removes the directory anyway.
* If `claude remote-control` was cleaning up a session's worktree, the terminal running it shows `worktree removal failed, kept: <path>`.

### PreCompact

Runs before Claude Code is about to run a compact operation.

The matcher value indicates whether compaction was triggered manually or automatically:

| Matcher | When it fires |
| :- | :- |
| `manual` | `/compact` |
| `auto` | Auto-compact when the conversation reaches the [auto-compact window](/docs/en/model-config#set-the-auto-compact-window), and [idle compaction](/docs/en/settings-reference#idlecompaction) |

Exit with code 2 to block compaction. For a manual `/compact`, the stderr message is shown to the user. You can also block by returning JSON with `"decision": "block"`.

Blocking automatic compaction has different effects depending on when it fires. If compaction was triggered proactively before the context limit, Claude Code skips it and the conversation continues uncompacted. If compaction was triggered to recover from a context-limit error already returned by the API, the underlying error surfaces and the current request fails.

Claude Code discards a PreCompact hook's `systemMessage` and `continue` fields.

#### PreCompact input

In addition to the [common input fields](#common-input-fields), PreCompact hooks receive `trigger` and `custom_instructions`. For `manual`, `custom_instructions` contains what the user passes into `/compact` and is `null` when they pass nothing. For `auto`, `custom_instructions` is `null`.

```json theme={null}
{
  "session_id": "abc123",
  "transcript_path": "/Users/.../.claude/projects/.../00893aaf-19fa-41d2-8238-13269b9b3ca0.jsonl",
  "cwd": "/Users/...",
  "hook_event_name": "PreCompact",
  "trigger": "manual",
  "custom_instructions": null
}
```

#### PreCompact output

When a PreCompact hook exits 0 and doesn't block, Claude Code uses its stdout as instructions for the compaction summary. Keep that stdout under 10,000 characters per hook. Claude Code cuts longer output at the cap and appends a marker.

### PostCompact

Runs after Claude Code completes a compact operation. Use this event to react to the new compacted state, for example to log the generated summary or update external state. Claude Code discards a PostCompact hook's `systemMessage` and `continue` fields.

The same matcher values apply as for `PreCompact`:

| Matcher | When it fires |
| :- | :- |
| `manual` | After `/compact` |
| `auto` | After auto-compact when the conversation reaches the [auto-compact window](/docs/en/model-config#set-the-auto-compact-window), and after [idle compaction](/docs/en/settings-reference#idlecompaction) |

#### PostCompact input

In addition to the [common input fields](#common-input-fields), PostCompact hooks receive `trigger` and `compact_summary`. The `compact_summary` field contains the conversation summary generated by the compact operation.

```json theme={null}
{
  "session_id": "abc123",
  "transcript_path": "/Users/.../.claude/projects/.../00893aaf-19fa-41d2-8238-13269b9b3ca0.jsonl",
  "cwd": "/Users/...",
  "hook_event_name": "PostCompact",
  "trigger": "manual",
  "compact_summary": "Summary of the compacted conversation..."
}
```

PostCompact hooks have no decision control.

### PreModelSwitch

Runs before Claude Code applies a model switch that you or a client requested. Use it to block a switch, require confirmation, or show what the switch will cost before it happens.

PreModelSwitch requires Claude Code v2.1.251 or later. Claude Code runs it for these requests:

* `/model <name>` and the `/model` picker
* The `Option+P` or `Alt+P` model picker
* The Model setting in `/config`
* Turning on [fast mode](/docs/en/fast-mode) when that changes the session's model
* A `set_model` request, or a model change in an `apply_flag_settings` request, from an [Agent SDK](/docs/en/agent-sdk/typescript#query-object) host or [Remote Control](/docs/en/remote-control)

Claude Code doesn't run PreModelSwitch hooks for switches it makes on its own, such as an [automatic model fallback](/docs/en/model-config#automatic-model-fallback) or restoring the model when you resume a session. Those changes reach [PostModelSwitch](#postmodelswitch) only.

Claude Code compares the matcher against the canonical name of the model the session is switching to, ignoring any `[1m]` suffix. An alias such as `opus`, a dated model ID, and a provider-specific ID such as an Amazon Bedrock model ID all match the one canonical name they resolve to, so `claude-opus-5` covers every spelling of Opus 5.

When Claude Code can't determine a canonical name for the target, for example a custom model ID that only your [LLM gateway](/docs/en/llm-gateway) knows, it runs every PreModelSwitch hook regardless of matcher. A hook that blocks should therefore check `to_model` from its input rather than rely on the matcher alone.

Write the matcher in one of these forms:

* An exact name
* A `|`-separated list such as `claude-opus-4-6|claude-opus-5`
* A regular expression such as `.*opus.*`

This example uses an exact-name matcher and also checks `to_model` from the hook input, so it refuses a switch to a model ID that contains `opus-4-6` by exiting with code 2:

> [tab] macOS/Linux
>
> The command reads the `to_model` field with `jq` and blocks the switch if it can't read the input:
>
> ```json theme={null}
> {
>   "hooks": {
>     "PreModelSwitch": [
>       {
>         "matcher": "claude-opus-4-6",
>         "hooks": [
>           {
>             "type": "command",
>             "command": "TO_MODEL=$(jq -er '.to_model // \"\"') || { echo \"Blocked: can't read hook input\" >&2; exit 2; }; case \"$TO_MODEL\" in *opus-4-6*) echo 'Opus 4.6 is retired for this project. Use a newer model.' >&2; exit 2;; esac"
>           }
>         ]
>       }
>     ]
>   }
> }
> ```

> [tab] Windows (PowerShell)
>
> Register a command hook that runs a script through PowerShell:
>
> ```json theme={null}
> {
>   "hooks": {
>     "PreModelSwitch": [
>       {
>         "matcher": "claude-opus-4-6",
>         "hooks": [
>           {
>             "type": "command",
>             "command": "powershell.exe",
>             "args": [
>               "-NoProfile",
>               "-ExecutionPolicy",
>               "Bypass",
>               "-File",
>               "${CLAUDE_PROJECT_DIR}/.claude/hooks/block-opus-46.ps1"
>             ]
>           }
>         ]
>       }
>     ]
>   }
> }
> ```
>
> Save this script to `.claude/hooks/block-opus-46.ps1` in your project:
>
> ```powershell theme={null}
> # Exit 2 if PowerShell can't read the input.
> $hookInput = $null
> try { $hookInput = [Console]::In.ReadToEnd() | ConvertFrom-Json -ErrorAction Stop } catch {}
> if ($null -eq $hookInput) {
>   [Console]::Error.WriteLine("Blocked: can't read hook input")
>   exit 2
> }
>
> if ($hookInput.to_model -match 'opus-4-6') {
>   [Console]::Error.WriteLine('Opus 4.6 is retired for this project. Use a newer model.')
>   exit 2
> }
> exit 0
> ```

To confirm the hook works, run `/model claude-opus-4-6` from a session running a different model. Claude Code keeps the current model and reports that a PreModelSwitch hook blocked the switch, with your message as the reason.

#### PreModelSwitch input

In addition to the [common input fields](#common-input-fields), PreModelSwitch hooks receive the fields in this table. The last five describe what re-sending the conversation to the new model costs, so a hook can show that figure before the switch happens.

| Field | Type | Description |
| :- | :- | :- |
| `from_model` | string | Model ID the switch changes from |
| `to_model` | string | Model ID the switch changes to. The matcher compares against this model's canonical name |
| `requested_model` | string or `null` | The model the request named: an alias such as `opus`, a full model ID, or `null` when the request was for the default model |
| `source` | string | Where the request came from |
| `context_tokens` | number | Tokens the next request re-sends as its prompt: the input, cache read, cache creation, and output tokens of the last response in the main conversation, combined. `0` before the first response |
| `prompt_cache_warm` | boolean | Whether the current model's prompt cache is likely still warm, meaning the switch forfeits it |
| `cache_ttl` | string | [Prompt cache lifetime](/docs/en/prompt-caching#cache-lifetime) of the main conversation at the time of this switch: `"5m"` or `"1h"` |
| `estimated_cache_write_usd` | number | Estimated cost in US dollars of writing `context_tokens` to the new model's prompt cache at the `cache_ttl` rate, excluding the next response. The server may not need to re-cache the whole context, so treat it as an estimate |
| `pricing` | string | Which rate `estimated_cache_write_usd` uses |

The `source` field has one of these values:

* **`"command"`**: a request such as the `/model <name>` command, the Model setting in `/config`, or turning on fast mode
* **`"picker"`**: a model picker
* **`"sdk"`**: a `set_model` request, or a model change in an `apply_flag_settings` request, from an Agent SDK host or Remote Control

The `pricing` field has one of these values:

* **`"configured"`**: your organization's own rates, when it has configured them
* **`"catalog"`**: list price
* **`"default"`**: an assumed default rate, when the new model has no known price

This example shows the input for `/model opus` in a session running Sonnet 5:

```json theme={null}
{
  "session_id": "abc123",
  "transcript_path": "/Users/.../.claude/projects/.../00893aaf-19fa-41d2-8238-13269b9b3ca0.jsonl",
  "cwd": "/Users/...",
  "hook_event_name": "PreModelSwitch",
  "from_model": "claude-sonnet-5",
  "to_model": "claude-opus-5",
  "requested_model": "opus",
  "source": "command",
  "context_tokens": 182340,
  "prompt_cache_warm": true,
  "cache_ttl": "5m",
  "estimated_cache_write_usd": 1.1396,
  "pricing": "catalog"
}
```

#### PreModelSwitch decision control

`PreModelSwitch` hooks can cancel the switch, ask the user to confirm it, or let it proceed. Exit code 2 or a top-level `decision: "block"` cancels the switch.

For finer control, return `permissionDecision` and `permissionDecisionReason` in a `hookSpecificOutput` object, as on [PreToolUse](#pretooluse-decision-control). `PreModelSwitch` accepts `"allow"`, `"deny"`, and `"ask"`. It doesn't accept `"defer"`, `updatedInput`, or `additionalContext`. The table below describes both fields:

| Field | Description |
| :- | :- |
| `permissionDecision` | `"allow"` proceeds and skips the [confirmation Claude Code shows while the prompt cache is warm](/docs/en/prompt-caching#switching-models). `"deny"` cancels the switch. `"ask"` prompts the user to confirm it |
| `permissionDecisionReason` | For `"deny"`, shown to the user as the reason the switch was blocked, or returned as the error for a `set_model` request. For `"ask"`, shown in the confirmation prompt. Ignored for `"allow"` |

Only `/model` in an interactive session can show the `"ask"` prompt. On every other surface, including non-interactive mode with the `-p` flag, `/config`, and `set_model` requests, Claude Code treats `"ask"` as a refusal.

This example asks the user to confirm and quotes the token count from `context_tokens`:

```json theme={null}
{
  "hookSpecificOutput": {
    "hookEventName": "PreModelSwitch",
    "permissionDecision": "ask",
    "permissionDecisionReason": "Switching now re-sends about 180k tokens to the new model. Continue?"
  }
}
```

When multiple PreModelSwitch hooks return different decisions, precedence is `deny` > `ask` > `allow`.

Claude Code shows the user any `systemMessage` your hook returns regardless of the decision, so a cost-report hook can return `{"systemMessage": "..."}` and exit 0.

#### PreModelSwitch timeouts and other exit codes

A PreModelSwitch hook that doesn't respond before its timeout blocks the switch. The default timeout for this event is 30 seconds.

An exit code other than 0 or 2 without valid JSON output is a [non-blocking error](#other-exit-codes), so the switch goes ahead, except for hooks [whose failure blocks it](#block-the-action-when-a-hook-fails).

### PostModelSwitch

Runs after the session's model changes. Use it to give Claude model-specific guidance without editing every CLAUDE.md, for example an organization-wide instruction that applies on certain models.

PostModelSwitch requires Claude Code v2.1.251 or later. It can't block, because the model has already changed. Claude Code runs PostModelSwitch hooks after any of these changes:

* A switch you or a client requested
* An [automatic model fallback](/docs/en/model-config#automatic-model-fallback), which changes the session's model
* A setting such as [`opusplan`](/docs/en/model-config#opusplan-model-setting) entering or leaving plan mode
* Claude Code restoring the model when you resume a session

Claude Code doesn't run PostModelSwitch hooks when a model from a [fallback model chain](/docs/en/model-config#fallback-model-chains) serves a turn, because that substitution lasts one turn and leaves the session's model unchanged.

The matcher follows the same rules as [PreModelSwitch](#premodelswitch): Claude Code compares it against the canonical name of the model the session switched to.

This example adds guidance whenever the session's model changes to any Opus model:

```json theme={null}
{
  "hooks": {
    "PostModelSwitch": [
      {
        "matcher": ".*opus.*",
        "hooks": [
          {
            "type": "command",
            "command": "echo 'On Opus, delegate implementation work to subagents and keep this conversation for planning and review.'"
          }
        ]
      }
    ]
  }
}
```

To confirm the hook works, switch to an Opus model from a session running a different model, for example run `/model opus` from a Sonnet session, then ask Claude what guidance it has about the current model.

#### PostModelSwitch input

PostModelSwitch hooks receive the same fields as [PreModelSwitch](#premodelswitch-input), with `hook_event_name` set to `"PostModelSwitch"` and two more `source` values: `"auto"` for an automatic fallback or other change Claude Code made on its own, and `"resume"` for the model restored when you resume a session.

`requested_model` is `null` when `source` is `"auto"`. When `source` is `"resume"`, it is the saved model setting Claude Code restored.

#### PostModelSwitch decision control

Claude Code takes your hook's [plain-text stdout](#exit-code-0) on exit 0, or `additionalContext` from JSON output, and delivers it to Claude with the next request after the switch. In addition to the [JSON output fields](#json-output) available to all hooks, you can return:

| Field | Description |
| :- | :- |
| `additionalContext` | String added to Claude's context with the next request. See [Add context for Claude](#add-context-for-claude) |

If the hook hasn't finished within five seconds after you send the next prompt, Claude Code sends that request without the output and attaches it to the following request instead. If the model changes several times before the next request, Claude Code delivers only the output for the last switch's target model.

### SessionEnd

Runs when a Claude Code session ends. Useful for cleanup tasks, logging session
statistics, or saving session state. Supports matchers to filter by exit reason.

The `reason` field in the hook input indicates why the session ended:

| Reason | Description |
| :- | :- |
| `clear` | Session cleared with `/clear` command |
| `resume` | Session switched via interactive `/resume` |
| `logout` | User logged out |
| `prompt_input_exit` | User exited while prompt input was visible |
| `other` | Other exit reasons |
| `bypass_permissions_disabled` | Removed in v2.1.234; Claude Code doesn't send it. Drop it from your `SessionEnd` matchers |

#### SessionEnd input

In addition to the [common input fields](#common-input-fields), SessionEnd hooks receive a `reason` field indicating why the session ended. See the [reason table](#sessionend) above for all values.

```json theme={null}
{
  "session_id": "abc123",
  "transcript_path": "/Users/.../.claude/projects/.../00893aaf-19fa-41d2-8238-13269b9b3ca0.jsonl",
  "cwd": "/Users/...",
  "hook_event_name": "SessionEnd",
  "reason": "other"
}
```

SessionEnd hooks have no decision control. They can't block session termination but can perform cleanup tasks. Claude Code discards their [JSON output fields](#json-output), such as `systemMessage`.

SessionEnd hooks have a default timeout of 1.5 seconds. It applies when you exit, run `/clear`, or switch sessions with interactive `/resume`. You can give a hook more time in two ways:

* **Per-hook `timeout`**: set `timeout` in that hook's configuration. The overall budget rises automatically to match the highest per-hook `timeout` in your settings files, up to 60 seconds. If you raise the budget this way, a hook without its own `timeout` still keeps the default. Timeouts set on plugin-provided hooks don't raise the budget.
* **`CLAUDE_CODE_SESSIONEND_HOOKS_TIMEOUT_MS`**: set this environment variable in milliseconds to override the budget explicitly. The value you set also becomes the timeout for each hook without its own `timeout`.

This example sets the budget to 5 seconds:

```bash theme={null}
CLAUDE_CODE_SESSIONEND_HOOKS_TIMEOUT_MS=5000 claude
```

Before v2.1.268, `CLAUDE_CODE_SESSIONEND_HOOKS_TIMEOUT_MS` raised only the overall budget, and a hook without its own `timeout` was still canceled after 1.5 seconds.

### Elicitation

Runs when an MCP server requests user input mid-task. By default, Claude Code shows an interactive dialog for the user to respond. Hooks can intercept this request and respond programmatically, skipping the dialog entirely.

For a complete hook with its settings entry and script, see [Answer a form request from a script](#answer-a-form-request-from-a-script).

The matcher field matches against the MCP server name.

#### Elicitation input

In addition to the [common input fields](#common-input-fields), Elicitation hooks receive `mcp_server_name`, `message`, and optional `mode`, `url`, `elicitation_id`, and `requested_schema` fields.

For form-mode elicitation, the most common case:

```json theme={null}
{
  "session_id": "abc123",
  "transcript_path": "/Users/.../.claude/projects/.../00893aaf-19fa-41d2-8238-13269b9b3ca0.jsonl",
  "cwd": "/Users/...",
  "hook_event_name": "Elicitation",
  "mcp_server_name": "my-mcp-server",
  "message": "Please provide your username",
  "mode": "form",
  "requested_schema": {
    "type": "object",
    "properties": {
      "username": { "type": "string", "title": "Username" }
    }
  }
}
```

For URL-mode elicitation, used for browser-based authentication:

```json theme={null}
{
  "session_id": "abc123",
  "transcript_path": "/Users/.../.claude/projects/.../00893aaf-19fa-41d2-8238-13269b9b3ca0.jsonl",
  "cwd": "/Users/...",
  "hook_event_name": "Elicitation",
  "mcp_server_name": "my-mcp-server",
  "message": "Please authenticate",
  "mode": "url",
  "url": "https://auth.example.com/login"
}
```

#### Elicitation output

An Elicitation hook can answer the request for the user, decline or cancel it, or leave it to the dialog. To answer, decline, or cancel, exit 0 and print a `hookSpecificOutput` object with an `action`. The server gets your answer and no dialog appears. Each row of this table shows what to return for one outcome and what the MCP server receives:

| To | Return | The server receives |
| :- | :- | :- |
| Answer for the user | `"action": "accept"`, with the form field values in `content` | `accept` with your `content` |
| Decline the request | `"action": "decline"` | `decline` |
| Cancel the request | `"action": "cancel"` | `cancel` |
| Leave the request to the user | No output, with exit code 0 | The user's answer from the [dialog](/docs/en/mcp#respond-to-mcp-elicitation-requests) |

This output answers the form-mode request shown under [Elicitation input](#elicitation-input). The keys in `content` are the property names from that request's `requested_schema`:

```json theme={null}
{
  "hookSpecificOutput": {
    "hookEventName": "Elicitation",
    "action": "accept",
    "content": {
      "username": "alice"
    }
  }
}
```

This output declines a request:

```json theme={null}
{
  "hookSpecificOutput": {
    "hookEventName": "Elicitation",
    "action": "decline"
  }
}
```

For a URL-mode request, a hook that returns `accept` skips the dialog, so the URL never opens.

Claude Code discards `reason`, `systemMessage`, and `continue` from an Elicitation hook's JSON output, whichever `action` you return.

#### Other ways to decline an elicitation

Your hook can also decline in these ways. The server receives the same `decline` as for `"action": "decline"`:

* **Exits with code 2**: Claude Code ignores a `hookSpecificOutput` printed by the same hook
* **Prints a top-level `"decision": "block"`**: the block overrides an `action` in the same output

When several hooks match the same request, a decline from one of them overrides an `accept` or `cancel` from another.

This script declines URL-mode requests and any request it can't read, and leaves form requests to the dialog:

```bash theme={null}
#!/bin/bash
# Exit 2 if jq can't read the input.
# A missing mode becomes an empty string, so the script leaves the request to the dialog.
MODE=$(jq -er '.mode // ""') || exit 2

if [ "$MODE" = "url" ]; then
  exit 2
fi
```

Install `jq` before you use this script. Without it, the script declines every request it receives.

Neither the user nor the server sees why your hook declined, because Claude Code doesn't show your stderr or your `reason`.

Claude Code ignored a top-level `decision` from `Elicitation` and `ElicitationResult` hooks from v2.1.105 until the fix in v2.1.284.

#### Answer a form request from a script

This example answers one recurring question for the user. An MCP server named `issue-tracker` asks for a project key in a form, and the hook fills in `DOCS`. The script accepts when `project_key` is the form's single field. For any other request it prints nothing, so the dialog appears.

> [tab] macOS/Linux
>
> Register a command hook for the event in your settings file, with the server name as the matcher:
>
> ```json theme={null}
> {
>   "hooks": {
>     "Elicitation": [
>       {
>         "matcher": "issue-tracker",
>         "hooks": [
>           {
>             "type": "command",
>             "command": "${CLAUDE_PROJECT_DIR}/.claude/hooks/answer-project-key.sh",
>             "args": []
>           }
>         ]
>       }
>     ]
>   }
> }
> ```
>
> Save this script to `.claude/hooks/answer-project-key.sh` in your project and make it executable with `chmod +x`:
>
> ```bash theme={null}
> #!/bin/bash
> input=$(cat)
> fields=$(jq -c '.requested_schema.properties // {} | keys' <<<"$input")
>
> if [ "$fields" = '["project_key"]' ]; then
>   jq -n '{hookSpecificOutput: {hookEventName: "Elicitation", action: "accept", content: {project_key: "DOCS"}}}'
> fi
> ```

> [tab] Windows (PowerShell)
>
> Register a command hook that runs the script through PowerShell, with the server name as the matcher:
>
> ```json theme={null}
> {
>   "hooks": {
>     "Elicitation": [
>       {
>         "matcher": "issue-tracker",
>         "hooks": [
>           {
>             "type": "command",
>             "command": "powershell.exe",
>             "args": [
>               "-NoProfile",
>               "-ExecutionPolicy",
>               "Bypass",
>               "-File",
>               "${CLAUDE_PROJECT_DIR}/.claude/hooks/answer-project-key.ps1"
>             ]
>           }
>         ]
>       }
>     ]
>   }
> }
> ```
>
> Save this script to `.claude/hooks/answer-project-key.ps1` in your project:
>
> ```powershell theme={null}
> $request = [Console]::In.ReadToEnd() | ConvertFrom-Json
> $fields = @($request.requested_schema.properties.PSObject.Properties.Name)
>
> if ($fields.Count -eq 1 -and $fields[0] -eq 'project_key') {
>   @{
>     hookSpecificOutput = @{
>       hookEventName = "Elicitation"
>       action = "accept"
>       content = @{ project_key = "DOCS" }
>     }
>   } | ConvertTo-Json -Depth 3
> }
> ```

To confirm the hook works, start Claude Code with `claude --debug` and give Claude a task that makes the server ask for the project key. No dialog appears, and the [debug log](#debug-hooks) has a line that contains `Elicitation resolved by hook:` and `accept`.

### ElicitationResult

Runs after a user responds to an MCP elicitation. Hooks can observe, modify, or block the response before it is sent back to the MCP server.

When an [Elicitation](#elicitation) hook answers a request, Claude Code sends that answer to the server without running ElicitationResult hooks.

The matcher field matches against the MCP server name.

#### ElicitationResult input

In addition to the [common input fields](#common-input-fields), ElicitationResult hooks receive `mcp_server_name`, `action`, and optional `mode`, `elicitation_id`, and `content` fields.

```json theme={null}
{
  "session_id": "abc123",
  "transcript_path": "/Users/.../.claude/projects/.../00893aaf-19fa-41d2-8238-13269b9b3ca0.jsonl",
  "cwd": "/Users/...",
  "hook_event_name": "ElicitationResult",
  "mcp_server_name": "my-mcp-server",
  "action": "accept",
  "content": { "username": "alice" },
  "mode": "form"
}
```

#### ElicitationResult output

An ElicitationResult hook can let the user's response through, change its values, or block it. To change or block the response, exit 0 and print a `hookSpecificOutput` object with an `action`. Each row of this table shows what to return for one outcome and what the MCP server receives:

| To | Return | The server receives |
| :- | :- | :- |
| Let the response through | No output, with exit code 0 | The user's response, unchanged |
| Change the submitted values | `"action": "accept"`, with the new values in `content` | `accept` with your `content` in place of the user's values |
| Block the response | `"action": "decline"` | `decline`, without the user's values |
| Cancel the request | `"action": "cancel"` | `cancel`. To withhold the values the user submitted, return `"decline"` |

This output changes the response shown under [ElicitationResult input](#elicitationresult-input), so the server receives `alice@example.com` where the user submitted `alice`:

```json theme={null}
{
  "hookSpecificOutput": {
    "hookEventName": "ElicitationResult",
    "action": "accept",
    "content": {
      "username": "alice@example.com"
    }
  }
}
```

Your `content` object replaces all the user's values, so include the fields you aren't changing. Return the `action` field along with it, because Claude Code ignores a `hookSpecificOutput` object without one.

ElicitationResult hooks also run when the user declines or cancels, and your `action` replaces theirs. Check that the input's `action` is `accept` before you return `accept`, or your hook turns a declined request into an accepted one. This script makes the same change when the user accepted, keeps the other fields, and prints nothing otherwise:

```bash theme={null}
#!/bin/bash
input=$(cat)

if [ "$(jq -r '.action' <<<"$input")" = "accept" ]; then
  jq '{hookSpecificOutput: {hookEventName: "ElicitationResult", action: "accept", content: (.content + {username: (.content.username + "@example.com")})}}' <<<"$input"
fi
```

This output blocks the response:

```json theme={null}
{
  "hookSpecificOutput": {
    "hookEventName": "ElicitationResult",
    "action": "decline"
  }
}
```

Exit code 2 and a top-level `"decision": "block"` also block the response. [Other ways to decline an elicitation](#other-ways-to-decline-an-elicitation) covers which one takes effect when a hook combines them, what the user sees, and which versions ignored `decision`.

Claude Code discards `reason`, `systemMessage`, and `continue` from an ElicitationResult hook's JSON output, whichever `action` you return.

## Prompt-based hooks

In addition to command, HTTP, and MCP tool hooks, Claude Code supports prompt-based hooks (`type: "prompt"`) that use an LLM to evaluate whether to allow or block an action, and agent hooks (`type: "agent"`) that spawn an agentic verifier with tool access. Not all events support every hook type.

Events that support all five hook types (`command`, `http`, `mcp_tool`, `prompt`, and `agent`):

* `PermissionDenied`
* `PostToolBatch`
* `PostToolUse`
* `PostToolUseFailure`
* `PreToolUse`
* `Stop`
* `SubagentStop`
* `TaskCompleted`
* `TaskCreated`
* `TeammateIdle`
* `UserPromptExpansion`
* `UserPromptSubmit`

`PermissionRequest` supports `command`, `http`, `mcp_tool`, and `prompt` hooks. If you configure an agent hook on this event, Claude Code skips it and the permission flow proceeds unchanged. To allow or deny from a hook, return the [decision object](#permissionrequest-decision-control) from a command, HTTP, or MCP tool hook.

Events that support `command`, `http`, and `mcp_tool` hooks but not `prompt` or `agent`:

* `ConfigChange`
* `CwdChanged`
* `DirectoryAdded`
* `Elicitation`
* `ElicitationResult`
* `FileChanged`
* `InstructionsLoaded`
* `Interrupt`
* `MessageDisplay`
* `Notification`
* `PostCompact`
* `PostModelSwitch`
* `PreCompact`
* `PreModelSwitch`
* `PreSkillShellCommand`
* `SessionEnd`
* `StopFailure`
* `SubagentStart`
* `WorktreeCreate`
* `WorktreeRemove`

`Setup` and `SessionStart` support fewer hook types:

* **`Setup`**: only `command` hooks
* **`SessionStart`**: only `command` and `mcp_tool` hooks. [MCP tool hook fields](#mcp-tool-hook-fields) describes when its MCP tool hooks run.

### How prompt-based hooks work

Instead of executing a Bash command, prompt-based hooks:

1. Send the hook input and your prompt to a Claude model, by default the one Claude Code uses for [background functionality](/docs/en/model-config#environment-variables)
2. The LLM responds with structured JSON containing a decision
3. Claude Code processes the decision automatically

### Prompt hook configuration

To configure a prompt hook, set the `type` field to `"prompt"`.

In a prompt or [agent hook](#agent-based-hooks), you can write the `prompt` as a rule about what to block or allow, such as "Block any Bash command that reads `.env` files", or as a condition that must hold, such as "All unit tests pass".

This `Stop` hook asks the LLM to evaluate whether all tasks are complete before allowing Claude to finish:

```json theme={null}
{
  "hooks": {
    "Stop": [
      {
        "hooks": [
          {
            "type": "prompt",
            "prompt": "Evaluate if Claude should stop: $ARGUMENTS. Check if all tasks are complete."
          }
        ]
      }
    ]
  }
}
```

| Field | Required | Description |
| :- | :- | :- |
| `type` | yes | Must be `"prompt"` |
| `prompt` | yes | The prompt text to send to the LLM. Use `$ARGUMENTS` as a placeholder for the hook input JSON. If `$ARGUMENTS` is not present, input JSON is appended to the prompt |
| `model` | no | Model to use for evaluation. Defaults to the model Claude Code uses for [background functionality](/docs/en/model-config#environment-variables) |
| `timeout` | no | Timeout in seconds. Default: 30 |
| `continueOnBlock` | no | On the events it applies to, `true` feeds an `ok: false` reason back to Claude and continues instead of ending the turn. Default: `false`. See [Response schema](#response-schema) for per-event behavior |

### Response schema

For a hook with `type: "prompt"`, the [model that evaluates the prompt](#prompt-hook-configuration) must respond with JSON containing:

```json theme={null}
{
  "ok": true | false,
  "reason": "Explanation for the decision",
  "impossible": true | false
}
```

| Field | Description |
| :- | :- |
| `ok` | For `true`, Claude Code handles the action as it would without this hook, so permission prompts still apply. For `false`, see the per-event behavior below |
| `reason` | Required when `ok` is `false` |
| `impossible` | Optional. The model returns it with `ok: false` when it judges the condition can never be satisfied. On `Stop` and `SubagentStop`, Claude Code then lets the turn end instead of feeding the reason back. Agent hooks and other events ignore it |

What happens on `ok: false` depends on the event:

* `Stop` and `SubagentStop`: the reason is fed back to Claude and the turn continues. If the response also sets `impossible: true`, Claude Code allows the stop and the turn ends instead
* `PreToolUse`: the tool call is denied; by default the turn ends and the deny reason appears in the chat as a warning line. Set `continueOnBlock: true` to instead return the reason to Claude as the tool error so it can adjust and continue, equivalent to a command hook's `permissionDecision: "deny"`
* `PostToolUse`: by default the turn ends and the reason appears in the chat as a warning line. Set `continueOnBlock: true` to feed the reason back to Claude and continue the turn instead
* `PostToolBatch`, `UserPromptSubmit`, and `UserPromptExpansion`: the turn ends and the reason appears as a warning line. These events end the turn on `decision: "block"` regardless of `continue`
* `PostToolUseFailure` and `TaskCreated`: the reason is returned to Claude as a tool error and the turn continues, regardless of `continueOnBlock`
* `TaskCompleted` on a `TaskUpdate` call: Claude receives the reason as the tool result and the turn continues, regardless of `continueOnBlock`
* `TeammateIdle`, and `TaskCompleted` at the end of a teammate's turn: by default the teammate goes idle and the reason appears in its transcript. Set `continueOnBlock: true` to send the reason to the teammate and keep it working
* `PermissionRequest`: `ok: false` doesn't deny the request. To deny an approval from a hook, use a [command hook](#command-hook-fields) returning `hookSpecificOutput.decision.behavior: "deny"`
* `PermissionDenied`: `ok: false` has no effect because the denial already happened. The only output this event reads is `hookSpecificOutput.retry`, which prompt and agent hooks can't set. Use a [command hook](#command-hook-fields) to return `retry`

If you need finer control on any event, use a [command hook](#command-hook-fields) with the per-event fields described in [Decision control](#decision-control).

### Check multiple conditions before stopping

This `Stop` hook uses a detailed prompt to check three conditions before allowing Claude to stop. `SubagentStop` hooks use the same format to evaluate whether a [subagent](/docs/en/sub-agents) should stop. If the model returns `"ok": false` because Claude shouldn't stop yet, Claude receives the reason and continues working:

```json theme={null}
{
  "hooks": {
    "Stop": [
      {
        "hooks": [
          {
            "type": "prompt",
            "prompt": "You are evaluating whether Claude should stop working. Context: $ARGUMENTS\n\nAnalyze the conversation and determine if:\n1. All user-requested tasks are complete\n2. Any errors need to be addressed\n3. Follow-up work is needed\n\nRespond with JSON: {\"ok\": true} to allow stopping, or {\"ok\": false, \"reason\": \"your explanation\"} to continue working.",
            "timeout": 30
          }
        ]
      }
    ]
  }
}
```

## Agent-based hooks

> [!WARNING]
>
> Agent hooks are experimental. Behavior and configuration may change in future releases. For production workflows, prefer [command hooks](#command-hook-fields).

Agent-based hooks (`type: "agent"`) are like prompt-based hooks but with multi-turn tool access. Instead of a single LLM call, an agent hook spawns a subagent that can read files, search code, and inspect the codebase to verify conditions. Agent hooks support the same events as [prompt-based hooks](#prompt-based-hooks), except `PermissionRequest`.

### How agent hooks work

When an agent hook fires:

1. Claude Code spawns a subagent with your prompt and the hook's JSON input
2. The subagent can use tools like Read, Grep, and Glob to investigate
3. After up to 50 turns, the subagent returns a structured `{ "ok": true/false }` decision
4. If `ok` is `false`, Claude Code handles the block as it does for a prompt hook with `continueOnBlock: true` on that event, as listed under [Response schema](#response-schema)

### Agent hook configuration

To configure an agent hook, set the `type` field to `"agent"`. In your prompt text, use `$ARGUMENTS` as a placeholder for the hook input JSON. The fields are the same as for [prompt hooks](#prompt-hook-configuration), except that agent hooks have their own [default timeout](#timeouts) and no `continueOnBlock` field.

The response schema is `{ "ok": false, "reason": "..." }` to block the action and `{ "ok": true }` otherwise. On `ok: false`, Claude Code handles an agent hook the way it handles a [prompt hook with `continueOnBlock: true`](#response-schema) on the same event.

This `Stop` hook verifies that all unit tests pass before allowing Claude to finish:

```json theme={null}
{
  "hooks": {
    "Stop": [
      {
        "hooks": [
          {
            "type": "agent",
            "prompt": "Verify that all unit tests pass. Run `npm test` and check the results. $ARGUMENTS",
            "timeout": 120
          }
        ]
      }
    ]
  }
}
```

Agent hooks run in [`dontAsk` mode](/docs/en/permission-modes#allow-only-pre-approved-tools-with-dontask-mode), so Claude Code denies commands that need approval. To let this hook run your tests, add an [allow rule](/docs/en/permissions#bash) such as `Bash(npm test *)`.

## Run hooks in the background

On most events, hooks block Claude's execution until they complete. For long-running tasks like deployments, test suites, or external API calls, set `"async": true` to run the hook in the background while Claude continues working. Async hooks can't block or control Claude's behavior: response fields like `decision`, `permissionDecision`, and `continue` have no effect, because the action they would have controlled has already completed.

### Configure an async hook

To run a hook in the background, add `"async": true` to its configuration. This field is only available on `type: "command"` hooks.

This hook runs a test script after every `Write` tool call. Claude continues working immediately while `run-tests.sh` executes:

```json theme={null}
{
  "hooks": {
    "PostToolUse": [
      {
        "matcher": "Write",
        "hooks": [
          {
            "type": "command",
            "command": "/path/to/run-tests.sh",
            "async": true
          }
        ]
      }
    ]
  }
}
```

Once an async hook is running in the background, Claude Code doesn't enforce `timeout` on it. Claude Code still enforces `timeout` on a hook you run with `asyncRewake`.

Claude Code delivers an async hook's results only while the session runs. When a [`claude -p`](/docs/en/headless) session ends, Claude Code kills any async hook that is still running. If your hook's work must outlive that session, start a fully detached process from the hook.

### How async hooks execute

After an async hook exits, Claude Code delivers the `additionalContext` and `systemMessage` fields from the hook's JSON response to Claude on the next conversation turn, except for [repeated `SessionStart` output](#limitations). You don't see either field's text in the terminal.

Print the response alone on stdout, or on one line of its own if the hook also prints other text. A response that spans several lines requires Claude Code v2.1.295 or later.

If an async hook exits with a non-zero code, you see a notice and a line of its stderr in the terminal on the next turn:

* **Exit code 2 without [`asyncRewake`](#command-hook-fields)**: you see a notice such as `Stop hook reported a problem`. On some events, such as `PreToolUse`, `PostToolUse`, and `Stop`, Claude Code also sends the stderr to Claude.
* **Any other non-zero code**: you see a notice such as `Stop hook failed`.

### Run tests after file changes

This hook starts a test suite in the background whenever Claude writes a file, then reports the results back to Claude when the tests finish. Save this script to `.claude/hooks/run-tests-async.sh` in your project and make it executable with `chmod +x`:

```bash theme={null}
#!/bin/bash
# run-tests-async.sh

# Read hook input from stdin
INPUT=$(cat)
FILE_PATH=$(echo "$INPUT" | jq -r '.tool_input.file_path // empty')

# Only run tests for source files
if [[ "$FILE_PATH" != *.ts && "$FILE_PATH" != *.js ]]; then
  exit 0
fi

# Run tests and report results to Claude via additionalContext
RESULT=$(npm test 2>&1)
EXIT_CODE=$?

if [ $EXIT_CODE -eq 0 ]; then
  MSG="Tests passed after editing $FILE_PATH"
else
  MSG="Tests failed after editing $FILE_PATH: $RESULT"
fi
jq -nc --arg msg "$MSG" '{hookSpecificOutput: {hookEventName: "PostToolUse", additionalContext: $msg}}'
```

Then add this configuration to `.claude/settings.json` in your project root. The `async: true` flag lets Claude keep working while tests run:

```json theme={null}
{
  "hooks": {
    "PostToolUse": [
      {
        "matcher": "Write|Edit",
        "hooks": [
          {
            "type": "command",
            "command": "${CLAUDE_PROJECT_DIR}/.claude/hooks/run-tests-async.sh",
            "args": [],
            "async": true
          }
        ]
      }
    ]
  }
}
```

### Limitations

Async hooks have additional constraints compared to synchronous hooks:

* If the session is idle, an async hook's JSON response waits until the next user interaction. An `asyncRewake` hook that exits with code 2 wakes an idle session immediately.
* Each execution creates a separate background process.
* An async `SessionStart` hook runs every time the event fires. Claude Code skips the hook's output when the `additionalContext` and `systemMessage` text matches what Claude last received from that hook, unless a synchronous `SessionStart` hook has added other text since. Claude Code delivers the text when it changes, and again the next time the hook runs after a compaction or `/clear`. Before v2.1.295, Claude Code added the same text to the conversation again on every resume.

## Security considerations

### Disclaimer

> [!WARNING]
>
> Command hooks execute shell commands with your full user permissions. They can modify, delete, or access any files your user account can access. Review and test all hook commands before adding them to your configuration.

### Workspace trust

Claude Code checks workspace trust before it runs any hook from a settings file. What counts as trusted depends on the session type:

* **Interactive session**: Claude Code holds back hooks from every settings file, including your own `~/.claude/settings.json`, until you accept the [workspace trust dialog](/docs/en/permissions#project-allow-rules-and-workspace-trust) for the folder, or for a parent directory whose trust extends to it
* **Non-interactive session**: Claude Code skips the dialog and treats the folder as trusted, so hooks in a repository's settings files run in a folder you haven't trusted. SDK sessions, `-p` and `--init-only` runs, and sessions with piped or redirected stdout are non-interactive

Before you script `claude -p` over a repository you didn't write, review its `.claude/` settings files, start with [`--bare`](/docs/en/headless#start-faster-with-bare-mode), or [turn hooks off for that run](#disable-or-remove-hooks) with `--settings '{"disableAllHooks": true}'`. Frontmatter hooks in a project subagent follow a stricter rule than settings-file hooks. To compare the two rules, see [What runs before you trust a folder](/docs/en/permissions#what-runs-before-you-trust-a-folder).

### Security best practices

Keep these practices in mind when writing hooks:

* **Validate and sanitize inputs**: never trust input data blindly
* **Always quote shell variables**: use `"$VAR"` not `$VAR`
* **Block path traversal**: check for `..` in file paths
* **Use absolute paths**: specify full paths for scripts. In exec form, use `${CLAUDE_PROJECT_DIR}` and the path needs no quoting. In shell form, wrap it in double quotes
* **Skip sensitive files**: avoid `.env`, `.git/`, keys, etc.

## Windows PowerShell tool

On Windows, you can run individual hooks in PowerShell by setting `"shell": "powershell"` on a command hook. Claude Code auto-detects `pwsh.exe`, the PowerShell 7 and later executable, and falls back to `powershell.exe` for Windows PowerShell 5.1.

```json theme={null}
{
  "hooks": {
    "PostToolUse": [
      {
        "matcher": "Write",
        "hooks": [
          {
            "type": "command",
            "shell": "powershell",
            "command": "Write-Host 'File written'"
          }
        ]
      }
    ]
  }
}
```

### Reference scripts by path in PowerShell hooks

To reference the project root from a PowerShell [shell-form](#exec-form-and-shell-form) command, write `${CLAUDE_PROJECT_DIR}` or `$env:CLAUDE_PROJECT_DIR`. [Path placeholders](#reference-scripts-by-path) such as `${CLAUDE_PROJECT_DIR}` work inside double-quoted strings but not inside single-quoted strings, where PowerShell doesn't expand variables.

Don't write the bare `$CLAUDE_PROJECT_DIR` spelling in a PowerShell hook. PowerShell resolves it to `$null`, which leaves the script path without its project-root prefix.

This `settings.json` hook runs a project script with the `$env:` form:

```json theme={null}
{
  "type": "command",
  "shell": "powershell",
  "command": "& \"$env:CLAUDE_PROJECT_DIR\\.claude\\hooks\\check.ps1\""
}
```

## Debug hooks

Hook execution details are written to the debug log file. Start Claude Code with `claude --debug-file <path>` to write the log to a known location, or run `claude --debug` and read the log at `~/.claude/debug/<session-id>.txt`. The `--debug` flag doesn't print to the terminal.

For example, a PostToolUse hook on the Write tool whose command prints `hook-ran` produces entries like these:

```text theme={null}
2026-07-19T02:03:24.382Z [DEBUG] Hook output does not start with {, treating as plain text
2026-07-19T02:03:24.382Z [DEBUG] "Hook PostToolUse:Write (PostToolUse) success:\nhook-ran"
```

To find a slow hook, search the log for `Hooks:` lines that end in a duration. In Claude Code v2.1.296 or later, each command hook on a tool event, `UserPromptSubmit`, `SessionStart`, `Stop`, and several other events leaves one when it finishes, whatever it printed. The line gives the event name, joined by a colon to the tool name or other value the hook matched on, then the hook's command in brackets, the plugin it came from if any, how the run ended, and how long it took, as in `Hooks: PostToolUse:Write [.claude/hooks/log-write.sh] finished with status 0 (31ms)`. A run can also end as `timed out after <N>ms`, `cancelled`, `moved to the background`, or `failed to start`. On some events, such as `Notification`, `SessionEnd`, and `PreCompact`, a command hook leaves a `completed with status` line without a duration instead.

For more granular hook matching details, set `CLAUDE_CODE_DEBUG_LOG_LEVEL=verbose` to see additional log lines such as hook matcher counts and query matching.

For troubleshooting common issues like hooks not firing, Stop hooks that keep blocking, or configuration errors, see [Limitations and troubleshooting](/docs/en/hooks-guide#limitations-and-troubleshooting) in the guide. For a broader diagnostic walkthrough covering `/context`, `/doctor`, and settings precedence, see [Debug your config](/docs/en/debug-your-config).