# Interactive mode
Source: https://code.claude.com/docs/en/interactive-mode

Reference for keyboard shortcuts, input modes, and interactive features in Claude Code sessions.

## Keyboard shortcuts

> [!NOTE]
>
> Keyboard shortcuts may vary by platform and terminal. In [fullscreen rendering](/docs/en/fullscreen), press `?` in the transcript viewer to see available shortcuts there.
>
> **macOS users**: Option/Alt key shortcuts (`Alt+B`, `Alt+F`, `Alt+D`, `Alt+Y`, `Alt+P`) require configuring Option as Meta in your terminal. See [Enable Option key shortcuts on macOS](/docs/en/terminal-config#enable-option-key-shortcuts-on-macos) for the setting in each terminal.

### General controls

| Shortcut | Description | Context |
| :- | :- | :- |
| `Ctrl+C` | Interrupt, or clear input | Interrupts a running operation. If nothing is running, the first press clears the prompt input and a second press exits Claude Code. To get a cleared draft back, see [Bring back a cleared draft](#bring-back-a-cleared-draft) |
| `Ctrl+X Ctrl+K` | Stop all running [background subagents](/docs/en/sub-agents#run-subagents-in-foreground-or-background) in this session, and turn off [artifact auto-replies](/docs/en/artifacts#let-claude-reply-to-comments-on-its-own) for the rest of it. Press twice within 3 seconds to confirm. You can press it while a background subagent's permission prompt is open | Subagent control |
| `Ctrl+D` | Exit Claude Code session | The first press shows a confirmation hint and a second press within 800ms exits. When the prompt has text, `Ctrl+D` deletes the character after the cursor instead |
| `Ctrl+G` or `Ctrl+X Ctrl+E` | Open in default text editor | Edit your prompt or custom response in your default text editor. `Ctrl+X Ctrl+E` is the readline-native binding. Turn on **Show last response in external editor** in `/config` to prepend Claude's previous reply as `#`-commented context above your prompt; Claude Code strips the comment block when you save |
| `Ctrl+L` | Redraw the screen | Forces a full terminal redraw, keeping input and conversation history. Use this to recover if the display becomes garbled or partially blank. See [Clear the conversation](/docs/en/fullscreen#clear-the-conversation) for fullscreen rendering |
| `Ctrl+O` | Toggle transcript viewer | Shows detailed tool usage and execution, with a timestamp and the model used on each assistant message. Also expands lines that collapse by default, such as MCP calls, shown as a single `Called slack 3 times` line, and [messages from your other sessions](/docs/en/cross-session-messaging#what-a-message-looks-like), shown as a one-line `Message from @<sender>` preview |
| `Ctrl+R` | Reverse search command history | Search through previous commands interactively |
| `Ctrl+V` or `Cmd+V` (iTerm2) or `Alt+V` (Windows and WSL) | Paste image from clipboard | Inserts an `[Image #N]` chip at the cursor so you can reference it positionally in your prompt. On WSL, both `Ctrl+V` and `Alt+V` are bound; use `Alt+V` if your terminal intercepts `Ctrl+V` |
| `Ctrl+B` | Background running tasks | Backgrounds Bash commands and agents. Tmux users press twice |
| `Ctrl+T` | Toggle Claude's task checklist | Show or hide [Claude's to-do checklist](#task-list) in the status area. This is not the background-task view; use [`/tasks`](/docs/en/commands#all-commands) to see running shells and subagents |
| `Ctrl+S` | Stash or restore prompt | With text in the input, stashes it and clears the prompt. Pressed again on an empty prompt, restores the stashed text, cursor position, pasted content, and input mode, so a stashed `!` [shell command](#shell-mode-with-prefix) comes back in shell mode |
| `Ctrl+Z` | Suspend Claude Code | Unix only. Suspends the process to your shell; run `fg` to resume |
| `Left/Right arrows` | Cycle through dialog tabs | Navigate between tabs in permission dialogs and menus. In a tabbed dialog, the keys switch tabs while the tab row has focus. See [Tabs actions](/docs/en/keybindings#tabs-actions) for how focus moves |
| `Tab` | Accept an autocomplete suggestion, or add a comment to a permission answer | While autocomplete suggestions are showing in the prompt input, accepts the selected suggestion. On most permission prompts, with **Yes** or **No** focused, opens a comment field on that option, and pressing it again closes the field. See [add a comment when you answer a permission prompt](/docs/en/permissions#add-a-comment-when-you-answer-a-permission-prompt) |
| `Up/Down arrows` or `Ctrl+P`/`Ctrl+N` | Move cursor or navigate command history | When the input spans more than one visual row, whether wrapped or multiline, first moves the cursor within the prompt. Once the cursor is on the first or last visual row, pressing again navigates command history. While you have messages queued, `Up` from the first row instead [takes them back](#take-back-what-you-queued) |
| `Esc` | Interrupt Claude, or close a dialog | Stop the current response or tool call mid-turn so you can redirect. Claude keeps the work done so far. If you have [messages queued](#queue-messages-while-claude-works), Claude Code sends them next. When a dialog is open, `Esc` closes the dialog. While a footer item is selected, such as a row in the [subagent panel](/docs/en/sub-agents#run-subagents-in-foreground-or-background) below the prompt, `Esc` [deselects it](/docs/en/keybindings#footer-actions) instead of interrupting. On a permission prompt, `Esc` declines the action, the same as [**No** without a comment](/docs/en/permissions#add-a-comment-when-you-answer-a-permission-prompt) |
| `Esc` + `Esc` | Clear input draft, or rewind | Outside [vim mode](#vim-editor-mode), when the prompt input contains text, double `Esc` clears it and saves the draft to history so `Up` recalls it. When the input is empty, double `Esc` opens the [rewind menu](/docs/en/checkpointing#rewind-and-summarize) to restore or summarize code and conversation from a previous point. In vim mode, the menu opens from NORMAL mode |
| `Ctrl+Enter` or `Ctrl+X Ctrl+S` | Send queued messages now | Sends your [queued messages](#queue-messages-while-claude-works), and your draft with them, right away. [When Claude Code sends what you queued](#when-claude-code-sends-what-you-queued) covers what happens to the turn Claude is working on. In [shell mode](#shell-mode-with-prefix), the key only queues your command. In terminals that don't report extended keys, `Ctrl+Enter` arrives as plain `Enter`; `Ctrl+X Ctrl+S` works in any terminal. Requires Claude Code v2.1.275 or later |
| `Shift+Tab` | Cycle permission modes | Cycle through `default` (labeled Manual in the mode indicator) and `acceptEdits`, then `plan`, `bypassPermissions`, and `auto` where available. See [permission modes](/docs/en/permission-modes). On a file permission prompt, the same key closes an open [comment field](/docs/en/permissions#add-a-comment-when-you-answer-a-permission-prompt). With no field open, it selects the option that allows the action for the rest of the session, when the permission prompt offers that option. At the plan approval prompt, it approves the plan |
| `Option+P` (macOS) or `Alt+P` (Windows/Linux) | Switch model | Switch models without clearing your prompt |
| `Option+T` (macOS) or `Alt+T` (Windows/Linux) | Toggle extended thinking | Enable or disable extended thinking mode. Thinking stays on for [models such as Opus 5.5](/docs/en/model-config#where-you-cant-turn-thinking-off). Works on macOS without configuring Option as Meta |
| `Option+O` (macOS) or `Alt+O` (Windows/Linux) | Toggle fast mode | Enable or disable [fast mode](/docs/en/fast-mode) |
| `Shift+Up` / `Shift+Down`, or `Ctrl+X` then `=` / `-` | Change effort level | Move to the next higher or lower effort level for the current session. See the [shortcut requirements](/docs/en/model-config#change-the-effort-level-with-keyboard-shortcuts) |

### Text editing

| Shortcut | Description | Context |
| :- | :- | :- |
| `Ctrl+A` | Move cursor to start of current line | In multiline input, moves to the start of the current logical line |
| `Ctrl+E` | Move cursor to end of current line | In multiline input, moves to the end of the current logical line |
| `Ctrl+K` | Delete to end of line | Stores deleted text for pasting |
| `Ctrl+U` | Delete from cursor to line start | Stores deleted text for pasting. Repeat to clear across lines in multiline input. On macOS, terminal emulators including iTerm2 and Terminal.app map `Cmd+Backspace` to this shortcut |
| `Ctrl+W` | Delete back to previous whitespace | Stores deleted text for pasting. One press removes a whole path or `--flag=value`. To delete only the previous word, press `Option+Delete` on macOS or `Ctrl+Backspace` on Windows |
| `Ctrl+Y` | Paste deleted text | Pastes the text you last deleted with one of the word or line deletion shortcuts, such as `Ctrl+K`, `Ctrl+U`, or `Ctrl+W` |
| `Alt+Y` (after `Ctrl+Y`) | Cycle paste history | After pasting, cycle through previously deleted text. Requires [Option as Meta](#keyboard-shortcuts) on macOS |
| `Alt+B` | Move cursor back one word | Word navigation. Requires [Option as Meta](#keyboard-shortcuts) on macOS |
| `Alt+F` | Move cursor forward one word | Moves to the end of the current word, or to the end of the next word when the cursor is between words. Requires [Option as Meta](#keyboard-shortcuts) on macOS |
| `Alt+D` | Delete to end of word | Deletes to the end of the current word, or to the end of the next word when the cursor is between words. Stores deleted text for pasting. Requires [Option as Meta](#keyboard-shortcuts) on macOS |
| `Ctrl+_` or `Ctrl+Shift+-` | Undo last input edit | Restores the previous input text and cursor position |

### Word boundaries in editing shortcuts

The word shortcuts `Alt+B`, `Alt+F`, `Alt+D`, `Option+Delete`, and `Ctrl+Backspace` treat a word as a run of letters and digits, so punctuation such as `_`, `.`, and `/` separates words. With `src/utils/foo.ts` in the prompt, repeated presses of `Alt+B` stop at the start of `ts`, `foo`, `utils`, and `src`.

`Ctrl+W` is different: it ignores punctuation and deletes back to the previous whitespace, so one press removes all of `src/utils/foo.ts`.

In text written without spaces, such as Chinese or Japanese, the word shortcuts still move or delete one word at a time.

These readline conventions apply in Claude Code v2.1.261 and later. The [`keybindingFlavor`](/docs/en/settings-reference#keybindingflavor) setting that turned them on in earlier versions is deprecated and has no effect.

You can't remap these shortcuts in the [keybindings configuration file](/docs/en/keybindings), which has no actions for them.

### Theme and display

| Shortcut | Description | Context |
| :- | :- | :- |
| `Ctrl+T` | Toggle syntax highlighting for code blocks | Only works inside the `/theme` picker menu. Controls whether code in Claude's responses uses syntax coloring |

### Multiline input

| Method | Shortcut | Context |
| :- | :- | :- |
| Quick escape | `\` + `Enter` | Works in all terminals |
| Option key | `Option+Enter` | After enabling [Option as Meta](/docs/en/terminal-config#enable-option-key-shortcuts-on-macos) on macOS |
| Shift+Enter | `Shift+Enter` | Native in iTerm2, WezTerm, Ghostty, Kitty, Warp, Windows Terminal 1.25 or later. For other terminals, see [Enter multiline prompts](/docs/en/terminal-config#enter-multiline-prompts) |
| Control sequence | `Ctrl+J` | Works in any terminal without configuration |
| Paste mode | Paste directly | For code blocks, logs |

### Quick commands

| Shortcut | Description | Notes |
| :- | :- | :- |
| `/` at start | Command or skill | See [commands](#commands) and [skills](/docs/en/skills) |
| `!` at start | Shell mode | Run a command directly, add its output to the session, and have Claude respond to it |
| `@` | File path mention | Trigger file path autocomplete. In sessions with [cross-session messaging](/docs/en/cross-session-messaging#message-another-session), when you type at least one letter after the `@`, Claude Code also suggests your other live sessions on this machine, so you can tell Claude to message the one you pick. Requires Claude Code v2.1.232 or later |
| `:` | Emoji shortcode | Type a full `:name:` to insert the emoji, or two or more characters for suggestions. See [Emoji shortcodes](#emoji-shortcodes) |
| `?` on empty input | Toggle the shortcut help panel | Typing `?` when the input already contains text inserts the character |

### Transcript viewer

When the transcript viewer is open (toggled with `Ctrl+O`), these shortcuts are available. Run `/tui` with no argument to check which renderer is active. `Ctrl+E` can be rebound via [`transcript:toggleShowAll`](/docs/en/keybindings).

| Shortcut | Description |
| :- | :- |
| `?` | Toggle the keyboard shortcut help panel. Requires [fullscreen rendering](/docs/en/fullscreen) |
| `{` / `}` | Jump to the previous or next user prompt, like vim paragraph motion. Requires [fullscreen rendering](/docs/en/fullscreen) |
| `Ctrl+E` | Toggle show all content. Available in the classic renderer only, not in [fullscreen rendering](/docs/en/fullscreen) |
| `[` | Write the full conversation to your terminal's native scrollback so `Cmd+F`, tmux copy mode, and other native tools can search it. Requires [fullscreen rendering](/docs/en/fullscreen#search-and-review-the-conversation) |
| `v` | Write the conversation to a temporary file and open it in `$VISUAL` or `$EDITOR`. Requires [fullscreen rendering](/docs/en/fullscreen) |
| `q`, `Ctrl+C`, `Esc` | Exit transcript view. All three can be rebound via [`transcript:exit`](/docs/en/keybindings) |

### Voice input

| Shortcut | Description | Notes |
| :- | :- | :- |
| Hold or tap `Space` | Voice dictation | Requires [voice dictation](/docs/en/voice-dictation) to be enabled. Hold to record, or run `/voice tap` for tap-to-toggle. [Rebindable](/docs/en/voice-dictation#rebind-the-dictation-key) |

## Commands

Type `/` in Claude Code to see the commands available to you, or type `/` followed by any letters to filter. The `/` menu lists built-in commands, bundled and user-authored [skills](/docs/en/skills), and commands contributed by [plugins](/docs/en/plugins/overview) and [MCP servers](/docs/en/mcp#use-mcp-prompts-as-commands). Not all built-in commands are visible to every user since some depend on your platform or plan, and [a few available commands are hidden from the menu by design](/docs/en/commands#how-the-command-menu-matches-what-you-type) and run when you type their full name.

In [fullscreen rendering](/docs/en/fullscreen#use-the-mouse), the `/` command and `@` file suggestion lists also respond to the mouse: hovering highlights a row and clicking accepts it.

See the [commands reference](/docs/en/commands) for the full list of commands included in Claude Code.

### Complete a command mid-prompt

Command completion also works partway through a prompt: type `/` after a space, then the first letters of a name, as in `run the tests, then /com`. Only commands whose names start with those letters match, so a file path such as `/tmp/notes.md` doesn't keep a list open. Claude Code runs a command itself only when the command [starts your message](/docs/en/commands).

* **In [fullscreen rendering](/docs/en/fullscreen)**: the matches open as a list while you type, with no row highlighted, so `Enter` still sends your prompt as typed. Press `Tab` to insert the top match, or pick a row with the arrow keys and `Enter`.
* **Outside fullscreen**: the rest of the top match appears as ghost text at your cursor, with a count such as `+2` when more commands match. Press `Tab` to insert the only match, or to open the list when several match, then pick a row with the arrow keys and `Enter`.

In both renderers, press `Tab` on a bare mid-prompt `/` to list every command.

A plugin skill matches on its bare name too, so `/deploy` finds a skill named `myplugin:deploy-app`. When you insert the match, Claude Code writes the full `/myplugin:deploy-app`.

## Vim editor mode

Enable vim-style editing via `/config` → Editor mode.

### Mode switching

| Command | Action | From mode |
| :- | :- | :- |
| `Esc` or `Ctrl+[` | Enter NORMAL mode. In terminals that use the Kitty keyboard protocol, `Ctrl+[` requires v2.1.242 or later | INSERT, VISUAL |
| `i` | Insert before cursor | NORMAL |
| `I` | Insert at beginning of line | NORMAL |
| `a` | Insert after cursor | NORMAL |
| `A` | Insert at end of line | NORMAL |
| `o` | Open line below | NORMAL |
| `O` | Open line above | NORMAL |
| `v` | Start character-wise visual selection | NORMAL |
| `V` | Start line-wise visual selection | NORMAL |

### Remap INSERT-mode key sequences

The [`vimInsertModeRemaps`](/docs/en/settings-reference#viminsertmoderemaps) setting maps a two-key INSERT-mode sequence to Escape, so a mapping like `jj` returns you to NORMAL mode.

The following `~/.claude/settings.json` example turns on vim mode and maps `jj` to Escape:

```json theme={null}
{
  "editorMode": "vim",
  "vimInsertModeRemaps": { "jj": "<Esc>" }
}
```

Each key is exactly two printable characters typed in sequence, and `"<Esc>"` is the only supported target.

Typing the first character of a sequence inserts it normally. Pressing the second character within one second removes that pending character and switches to NORMAL mode, leaving neither character in your input. After the one-second window, or if a different key follows, both characters stay as literal text, so you can still type a word containing the sequence by pausing between the two keys.

Claude Code reads this setting from your user settings file, the `--settings` flag, and [managed settings](/docs/en/managed-settings) only. Entries in a project's `.claude/settings.json` or `.claude/settings.local.json` are ignored, so a checked-out repository can't remap your keystrokes.

### Navigation (NORMAL mode)

| Command | Action |
| :- | :- |
| `h`/`j`/`k`/`l` | Move left/down/up/right |
| `Space` | Move right |
| `w` | Next word |
| `e` | End of word |
| `b` | Previous word |
| `0` | Beginning of line |
| `$` | End of line |
| `^` | First non-blank character |
| `gg` | Beginning of input |
| `G` | Beginning of last line |
| `f{char}` | Jump to next occurrence of character on the current line |
| `F{char}` | Jump to previous occurrence of character on the current line |
| `t{char}` | Jump to just before next occurrence of character on the current line |
| `T{char}` | Jump to just after previous occurrence of character on the current line |
| `;` | Repeat last f/F/t/T motion |
| `,` | Repeat last f/F/t/T motion in reverse |
| `%` | Jump to the matching `()`, `[]`, or `{}` bracket, starting from the next bracket on the current line when the cursor isn't on a bracket. Requires Claude Code v2.1.301 or later |
| `/` | Open reverse history search, same as `Ctrl+R`. The empty search prompt shows a hint: press `Esc` then `i` then `/` to open the command menu instead |

> [!NOTE]
>
> In vim NORMAL mode, if the cursor is at the beginning or end of input and can't move further, `j`/`k` and `↑`/`↓` navigate command history instead. `←` on an empty prompt opens [agent view](/docs/en/agent-view) from NORMAL mode as well as INSERT.

### Editing (NORMAL mode)

| Command | Action |
| :- | :- |
| `x` | Delete character |
| `r{char}` | Replace character under cursor with `{char}` |
| `dd` | Delete line |
| `D` | Delete to end of line |
| `dw`/`de`/`db` | Delete word/to end/back |
| `df{char}`/`dt{char}` | Delete to and including, or up to, the next occurrence of a character on the current line |
| `dj`/`dk` | Delete the current line and the line below or above |
| `dgg`/`dG` | Delete from the current line to the first or last line |
| `d0`/`c0`/`y0` | Delete, change, or yank from the cursor back to the beginning of the line |
| `d%`/`c%`/`y%` | Delete, change, or yank from the cursor through the bracket that `%` jumps to. Requires Claude Code v2.1.301 or later |
| `cc` | Change line |
| `C` | Change to end of line |
| `cw`/`ce`/`cb` | Change word/to end/back |
| `s` | Substitute character: delete the character under the cursor and enter INSERT mode |
| `S` | Substitute line: clear the line and enter INSERT mode |
| `yy`/`Y` | Yank (copy) line |
| `yw`/`ye`/`yb` | Yank word/to end/back |
| `p` | Paste after cursor |
| `P` | Paste before cursor |
| `>>` | Indent line |
| `<<` | Dedent line |
| `J` | Join lines |
| `u` | Undo |
| `.` | Repeat last change |

### Text objects (NORMAL mode)

Text objects work with operators like `d`, `c`, and `y`:

| Command | Action |
| :- | :- |
| `iw`/`aw` | Inner/around word |
| `iW`/`aW` | Inner/around WORD (whitespace-delimited) |
| `i"`/`a"` | Inner/around double quotes |
| `i'`/`a'` | Inner/around single quotes |
| `i(`/`a(` | Inner/around parentheses |
| `i[`/`a[` | Inner/around brackets |
| `i{`/`a{` | Inner/around braces |

### Visual mode

Press `v` for character-wise selection or `V` for line-wise selection. Motions extend the selection, and operators act on it directly.

| Command | Action |
| :- | :- |
| `d`/`x` | Delete selection |
| `y` | Yank selection |
| `c`/`s` | Change selection |
| `p`/`P` | Replace selection with register contents |
| `r{char}` | Replace every selected character with `{char}` |
| `~`/`u`/`U` | Toggle, lowercase, or uppercase selection |
| `>`/`<` | Indent or dedent selected lines |
| `J` | Join selected lines |
| `o` | Swap cursor and anchor |
| `iw`/`aw`/`i"`/… | Select a text object |
| `v`/`V` | Toggle between character-wise and line-wise, or exit |

Block-wise visual mode with `Ctrl+V` is not supported.

### Cancel a question in vim mode

When you're typing your own answer in the `Other` row of a [question Claude asks](/docs/en/tools-reference#askuserquestion-tool-behavior), press `Esc` twice to cancel the question.

To cancel with a single key press instead, [bind another key to cancel the question](/docs/en/keybindings#cancel-a-question-with-one-key-press).

## Command history

Claude Code keeps a history of the prompts you type, and Up-arrow recall reaches prompts from past sessions of the same project:

* Running `/clear` starts a new session: recall then lists the new session's prompts first, with earlier sessions' prompts after them. The previous session's conversation is preserved and can be resumed.
* Submitting the same prompt twice in a row records one history entry, so pressing Up steps to the previous distinct prompt
* When you recall a prompt that included pasted text, Claude Code sends the full pasted content again when you resubmit. If the content has since been [cleaned up](/docs/en/claude-directory#cleaned-up-automatically), Claude Code doesn't send the literal `[Pasted text #N]` string; see [Paste large content](/docs/en/terminal-config#paste-large-content) for what happens to the prompt

### Bring back a cleared draft

To get back a draft you cleared with `Ctrl+C`, press `Up`, either right away or after you've sent a message or command:

* **Right after clearing the draft**: press `Up` once while the prompt is still empty. Requires Claude Code v2.1.288 or later.
* **After sending a message or command**: press `Up` to step back to the draft. Claude Code keeps the ten most recent cleared drafts for the current session, with their pasted text and images, and discards them when you exit. Requires Claude Code v2.1.292 or later.

### Reverse search with Ctrl+R

Press `Ctrl+R` to interactively search through your command history. In [fullscreen rendering](/docs/en/fullscreen), `Ctrl+R` opens a search dialog instead. Type to filter in the dialog, and press `Up` and `Down` to move through the list of matches, with a preview pane showing the start of the highlighted match.

In the dialog, press `Ctrl+S` to cycle the scope through this session, this project, and all projects. Press `Enter` or `Tab` to place a match in the prompt input, or `Esc` to cancel. The steps below describe the classic renderer's inline search:

1. **Start search**: press `Ctrl+R` to activate reverse history search
2. **Type query**: enter text to search for in previous commands. The current match appears in the prompt input.
3. **Navigate matches**: press `Ctrl+R` again to cycle through older matches
4. **Search scope**: the inline search always searches prompts from all projects
5. **Accept match**:
   * Press `Tab` or `Esc` to accept the current match and continue editing
   * Press `Enter` to accept and execute the command immediately
6. **Cancel search**:
   * Press `Ctrl+C` to cancel and restore your original input
   * Press `Backspace` on empty search to cancel

To find an earlier prompt when all you remember is something long you pasted into it, such as an error log, press `Ctrl+R` and type a word from the paste. Requires Claude Code v2.1.314 or later.

## Background Bash commands

Claude Code supports running Bash commands in the background, allowing you to continue working while long-running processes execute.

### How backgrounding works

When Claude Code runs a command in the background, it runs the command asynchronously and immediately returns a background task ID. Claude Code can respond to new prompts while the command continues executing in the background.

To run commands in the background, you can either:

* Prompt Claude Code to run a command in the background
* Press `Ctrl+B` to move a regular Bash tool invocation to the background. Tmux users must press `Ctrl+B` twice due to tmux's prefix key.

When a command reaches its timeout before it finishes, Claude Code can [move it to the background](/docs/en/tools-reference#foreground-commands-that-move-to-the-background). If you've turned background commands off with [`CLAUDE_CODE_DISABLE_BACKGROUND_TASKS`](/docs/en/env-vars#variables) or by starting in [bare mode](/docs/en/headless#start-faster-with-bare-mode), the command stops at its timeout. To change the timeout, set the [Bash timeout environment variables](/docs/en/tools-reference#timeout-and-output-limits).

**Key features:**

* Output is written to a file and Claude can retrieve it using the Read tool
* Background tasks have unique IDs for tracking and output retrieval
* Background tasks are automatically cleaned up when Claude Code exits. On macOS and Linux, when you stop a background task from [`/tasks`](/docs/en/commands) or Claude Code stops it at exit, processes that detached from the task's shell, such as ones started under `setsid` or `timeout`, stop too
* If you background the session instead of exiting it, your background tasks keep running in the background session. See [background a running session](/docs/en/agent-view#from-inside-a-session)
* Background tasks are automatically terminated if output exceeds 5GB, with a note in stderr explaining why
* On macOS and Linux, Claude Code stops your running background tasks when the operating system reports critical memory pressure, provided the session has been idle for at least 30 minutes and no turn or subagent is running
  * The [debug log](/docs/en/debug-your-config) says why tasks were stopped, or why a pressure event left them running
  * Set [`CLAUDE_CODE_DISABLE_BG_SHELL_PRESSURE_REAP`](/docs/en/env-vars) to `1` to turn off memory-pressure stops
* Background commands in a local session you work in from a terminal, the desktop app, or the VS Code extension have no time limit. In a session that runs unattended, such as a `-p` run or a cloud session, Claude Code stops a background command at its [time limit](/docs/en/tools-reference#time-limit-for-background-commands)
* A background command that a foreground [subagent](/docs/en/sub-agents#run-subagents-in-foreground-or-background) started ends when that subagent's run ends, whether it finished, failed, or was interrupted; see [When a background command stops](/docs/en/tools-reference#when-a-background-command-stops) in the tools reference

To turn off background commands, set the [`CLAUDE_CODE_DISABLE_BACKGROUND_TASKS`](/docs/en/env-vars#variables) environment variable to `1`. With it set, you also lose the `Ctrl+B` shortcut and [other background features](/docs/en/env-vars#variables), such as [running skills in the background](/docs/en/skills#run-skills-in-a-subagent). Starting in [bare mode](/docs/en/headless#start-faster-with-bare-mode) has the same effect.

**Common backgrounded commands:**

* Build tools (webpack, vite, make)
* Package managers (npm, yarn, pnpm)
* Test runners (jest, pytest)
* Development servers
* Long-running processes (docker, terraform)

### Shell mode with `!` prefix

Run shell commands directly without going through Claude by prefixing your input with `!`:

```bash theme={null}
! npm test
! git status
! ls -la
```

Use a separate terminal for commands that ask for a password or a confirmation. You can't type into a shell mode command while it runs in the Claude Code CLI. Without your input, the command might continue with an empty password or its default answer, which can be yes.

Shell mode:

* Adds the command and its output to the conversation context
* Shows real-time progress and output
* Supports the same `Ctrl+B` backgrounding for long-running commands
* Doesn't require Claude to interpret or approve the command
* Supports history-based autocomplete: type a partial command and press `Tab` to complete from previous `!` commands in the current project
* Supports live file path autocomplete: type a token containing a forward slash, such as `./src/` or `~/`, to see a dropdown of matching files and directories, then press `Tab` to accept. Use forward slashes on Windows too
* Exit with `Escape`, `Backspace`, or `Ctrl+U` on an empty prompt
* Pasting text that starts with `!` into an empty prompt enters shell mode automatically, matching typed `!` behavior

With sandboxing on, commands you type in shell mode run [outside the sandbox](/docs/en/sandbox-reference#what-runs-outside-the-sandbox) in most sessions.

Claude responds to the command output automatically once it lands in the transcript, so you can run `! npm test` and get an explanation of the failures without a second prompt. The response costs the same as sending a normal prompt. To add the output to context without a response instead, set [`respondToBashCommands`](/docs/en/settings-reference#respondtobashcommands) to `false` in `settings.json`.

## Queue messages while Claude works

Type a message and press `Enter` while Claude is working. Claude Code queues the message instead of interrupting the turn, and lists the queued entries in the conversation until it sends them. You can queue `!` [shell commands](#shell-mode-with-prefix) and most [commands](/docs/en/commands) the same way, apart from the commands, such as `/status`, that Claude Code runs as soon as you send them.

Sent and queued messages show in gray until Claude starts responding to them, so you can tell which messages Claude hasn't started on yet. If you queue a message with a selection attached from a [connected IDE](/docs/en/vs-code-settings#the-built-in-ide-mcp-server), it keeps the selection you had when you pressed `Enter`.

### When Claude Code sends what you queued

When a queued entry reaches Claude depends on what you queued.

* Messages: if you queue a message while Claude is running tool calls, Claude Code passes it to Claude as soon as those tool calls finish, within the same turn. When the turn ends with messages still queued, they go out without another key press, in the order you typed them
* Commands and shell commands: Claude Code holds them until the turn ends, then runs them one at a time, keeping the order you queued them in

To send what you queued without waiting, press `Ctrl+Enter`. Your queued messages go out right away, with your draft queued behind them if you had typed one. Requires Claude Code v2.1.275 or later.

If you queued a `!` shell command ahead of your messages, the key interrupts the turn. Otherwise, what happens to the turn depends on what Claude is doing when you press the key:

* Running shell commands, subagents, or other work that can move to the [background](#background-bash-commands): that work moves to the background and keeps running, and Claude reads your messages in the same turn
* Only writing a response, or running something that can't move to the background: Claude Code interrupts the turn and sends your messages next. Before v2.1.281, the key interrupted the turn in both cases

In [shell mode](#shell-mode-with-prefix), the key only queues your command. In terminals that don't report extended keys, `Ctrl+Enter` arrives as plain `Enter` and queues the draft instead; `Ctrl+X Ctrl+S` works in any terminal. Both keys are bindings of the [`chat:sendNow` action](/docs/en/keybindings#chat-actions).

Press `Esc` to interrupt the turn without submitting your draft. Claude Code keeps what you queued and sends it right away.

Claude Code runs some commands as soon as you send them instead of queueing them, among them `/model`, `/effort`, and `/fast`. Each of the three changes a setting: the model, the effort level, or fast mode. Whether Claude Code applies the new setting to the turn Claude is already working on, or only from your next turn, differs by command:

* [`/model`](/docs/en/model-config#setting-your-model): once you confirm the [cache warning](/docs/en/prompt-caching#switching-models), if Claude Code shows one, Claude Code uses the new model from the next request it makes in that turn
* `/effort`: the next message you send runs at the new level. To [start it in the turn Claude is already working on](/docs/en/model-config#when-a-new-effort-level-starts), queue a message while Claude is running tool calls
* `/fast`: the speed changes by your next turn, and [can change sooner when you turn fast mode off](/docs/en/fast-mode#toggle-fast-mode-while-claude-is-working). If turning fast mode on also [switches your model](/docs/en/prompt-caching#turning-on-fast-mode), Claude Code uses the new model from its next request in the running turn

### Background a session with messages queued

When the session moves to the background after you [press `←`](/docs/en/agent-view#switch-sessions-without-leaving-the-terminal), the messages you had queued move with it. Claude reads them there in the order you sent them.

Commands, `!` shell commands, and some messages can't move, such as a message with an [IDE selection](/docs/en/vs-code-settings#the-built-in-ide-mcp-server) attached. If you press `←` while one of them is queued, the session stays in the foreground and a notice that begins `Cannot open agents` appears. To background the session, get the entry out of the queue and then press `←` again:

* **Commands and `!` shell commands**: wait for them to run at the end of the turn, or [take them back](#take-back-what-you-queued) and clear the input box. While anything else is queued, you can't take `!` shell commands back, so wait for them to run.
* **Messages that can't move**: wait until Claude has read them

### Take back what you queued

Press `Up` from the first line of the input box to take back the queued messages and commands. Claude Code removes them from the queue and puts them in the input box, one per line, ahead of any text you had typed. Edit the text and press `Enter` to queue it again as one entry, or clear the input box to drop it.

Claude Code takes back queued shell commands only when the input box is empty and you have nothing else queued, and it switches the input box to shell mode when it does. Otherwise it leaves them in the queue, listed with their `!` prefix, and runs them after the turn ends.

If you take back queued text while `←` [waits to background the session](/docs/en/agent-view#switch-sessions-without-leaving-the-terminal), the text stays in the input box and Claude Code cancels the switch. If you take it back at the moment the session moves, the text disappears with the foreground screen: it wasn't sent. Each message you took back is saved as its own entry in [command history](#command-history). To recover one, reopen the session and press `Up` on an empty prompt with nothing queued.

## Prompt suggestions

When you first open a session, Claude Code shows a grayed-out example command in the prompt input to help you get started. It picks this from your project's git history, so the example reflects files you've been working on recently.

After Claude responds, Claude Code can suggest your next prompt based on your conversation history, such as a follow-up step from a multi-part request or a natural continuation of your workflow.

* Press `Tab` or `Right arrow` to place the suggestion in the prompt input, then `Enter` to submit
* Start typing to dismiss it

Claude Code generates each of these next-prompt suggestions with a short background request to the same model your session is using. The request counts toward your plan's usage limits or your API costs. Because it reuses the conversation's prompt cache, it is mostly cache reads plus a few output tokens.

### When Claude Code skips suggestions

In interactive mode, Claude Code leaves prompt suggestions off by default and hides the **Prompt suggestions** toggle in `/config` in a [session that doesn't fetch feature flags](/docs/en/env-vars#features-that-need-feature-flag-fetching), such as one on a third-party provider or through a Claude apps gateway, and in a [first session after an install or upgrade](/docs/en/env-vars#first-session-after-an-install-or-upgrade) whose flags haven't arrived yet.

Claude Code also skips individual suggestions in several situations, including:

* The prompt cache is cold, to avoid unnecessary cost
* After the first turn of a conversation, in some sessions
* The previous response ended in an error
* While you're in plan mode
* Your account is close to or at its usage limit. To keep this skip from applying until you reach the limit, set [`CLAUDE_CODE_ENABLE_PROMPT_SUGGESTION`](/docs/en/env-vars) to `true`
* In an [agent team](/docs/en/agent-teams), in teammates' sessions by default. The lead's session shows suggestions

The notice `Showing fewer prompt suggestions · use one to bring them back` means Claude Code is showing suggestions less often because you left many in a row unused. To return to the usual frequency, use a suggestion or set [`CLAUDE_CODE_ENABLE_PROMPT_SUGGESTION`](/docs/en/env-vars) to `true`.

In print mode, Claude Code doesn't generate suggestions by default. Pass [`--prompt-suggestions`](/docs/en/cli-reference#cli-flags) with `-p "<prompt>" --output-format stream-json --verbose` to have Claude Code emit a `prompt_suggestion` message after each turn that generates one. The generator skips very short conversations and cold prompt caches here too, so a single short `-p` query can emit none.

### Turn prompt suggestions off

To disable prompt suggestions entirely, use any of the following:

* Turn off **Prompt suggestions** in `/config`
* Set [`promptSuggestionEnabled`](/docs/en/settings-reference#promptsuggestionenabled) to `false` in your settings file
* Set the [`CLAUDE_CODE_ENABLE_PROMPT_SUGGESTION`](/docs/en/env-vars) environment variable to `false`, which takes precedence over the setting:
  ```bash theme={null}
  export CLAUDE_CODE_ENABLE_PROMPT_SUGGESTION=false
  ```

To turn prompt suggestions off across an organization, set `promptSuggestionEnabled` to `false` in [managed settings](/docs/en/managed-settings). Also set `CLAUDE_CODE_ENABLE_PROMPT_SUGGESTION` to `false` under the managed [`env`](/docs/en/settings-reference#env) key so that users can't re-enable them with their own environment variable.

## You should know suggestions

"You should know" looks for one thing you should know but might have missed, such as a tradeoff Claude chose without calling it out or a result that may be off. When it finds one, it shows a short note above the prompt input:

```text theme={null}
  Heads up · There was a change to how folder sharing starts in June, which may have bumped usage metrics artificially.
  1: Learn more   2: Knew this already   0: Dismiss
```

It's one of Claude Code's [built-in mods](/docs/en/plugins/mods/overview#mods-built-into-claude-code), a plugin built into Claude Code that is off by default. Requires Claude Code v2.1.287 or later.

While it's on, a side agent rereads the conversation from time to time as Claude works through a longer task. The side agent is a separate request to the same model and has no tools, so it can't read files, run commands, or change what Claude does.

If the mod is available for your organization, `/plugin` lists it when you connect to the Claude API directly with a claude.ai account or a Console API key. It doesn't when you connect through an [LLM gateway](/docs/en/llm-gateway) or a [Claude apps gateway](/docs/en/claude-apps-gateway), or get your key from an [`apiKeyHelper`](/docs/en/settings-reference#apikeyhelper). Even with a direct connection, these sessions don't list it:

* A session that [doesn't fetch the feature flags](/docs/en/env-vars#features-that-need-feature-flag-fetching) the mod depends on, such as one with `DISABLE_TELEMETRY` set
* A [first session after an install or upgrade](/docs/en/env-vars#first-session-after-an-install-or-upgrade) whose flags haven't arrived yet

To turn it on, run this at the Claude Code prompt:

```text theme={null}
/plugin enable cc-plugin-you-should-know@builtin
```

If the mod is missing from `/plugin`, the `/plugin enable` command says the plugin isn't installed in this project or [is blocked by your organization's policy](/docs/en/plugins/troubleshooting#plugin-is-blocked-by-your-organizations-policy-and-cannot-be-installed).

### Cost of checks

While the mod is on, checks are background requests to the same model your session is using, and they count toward your plan's usage limits or your API costs. Each check sends what's already in Claude's context, meaning the conversation so far with its tool results, followed by the mod's own instructions and the text of your recent notes. The conversation part is read from the session's [prompt cache](/docs/en/prompt-caching) on the same terms as Claude's own next request. The instructions, several thousand tokens of them, and the side agent's reply are billed in full on every check.

To watch the checks happen, set [`CLAUDE_CODE_YOU_SHOULD_KNOW_DEBUG=1`](/docs/en/env-vars) in your shell before you start Claude Code.

### Answer a note

To answer a "You should know" note, type only the digit shown beside your choice into an empty prompt input. A note offers these choices:

* **Learn more**: opens a short explanation under the note, with its own choices:
  * **Understood**: closes it and marks the topic as known
  * **Chat in main session**: quotes the note into your prompt input so you can add a question and send it to Claude
  * **Dismiss**: closes it without marking the topic as known
* **Knew this already**: closes the note and marks the topic as known.
* **Dismiss**: closes the note.

The main agent doesn't see a note unless you send it with **Chat in main session**.

Claude Code keeps your recent notes and the topics you marked as known in a file whose name starts with `cc-plugin-you-should-know` under `~/.claude/plugins/store/`. Claude Code deletes the file once no session has read or written it for the number of days in the [`cleanupPeriodDays`](/docs/en/settings-reference#cleanupperioddays) setting. To clear the notes and topics sooner, delete that file while no session is running.

### Turn off You should know

To turn off You should know, use either of the following:

* At the Claude Code prompt, run `/plugin disable cc-plugin-you-should-know@builtin`, or turn the plugin off from the [**Built-in** tab](/docs/en/plugins/mods/overview#mods-built-into-claude-code) in `/plugin`
* After you choose **Dismiss** on a note without opening **Learn more** first, choose **Turn off suggestions** on the `Dismissed.` line, which clears after 20 seconds

## Emoji shortcodes

Type a `:` followed by an emoji shortcode in the prompt input to insert the emoji.

* Type a complete shortcode such as `:heart:` and Claude Code replaces it with ❤️ as soon as you type the closing `:`
* Type `:` plus at least two characters of a name, such as `:hea`, to open a suggestion popup, then press `Tab` or `Enter` to insert the highlighted emoji

The shortcode must start the input or follow a space, so a `:` inside a word or URL doesn't open suggestions.

To turn the feature off, set [`emojiCompletionEnabled`](/docs/en/settings-reference#emojicompletionenabled) to `false` in `settings.json`. This disables both the suggestion popup and the inline replacement.

## Check spelling as you type

Claude Code can underline misspelled words in the prompt input while you type. It checks only the text in the input box, never Claude's replies or your files. It also checks nothing while the input box is in [shell mode](#shell-mode-with-prefix), `Ctrl+R` history search, or [voice dictation](/docs/en/voice-dictation).

Spell checking is off by default, and Claude Code checks nothing in [screen reader mode](/docs/en/accessibility).

### Prerequisites

* Install [aspell](https://github.com/GNUAspell/aspell), [hunspell](https://github.com/hunspell/hunspell), or [ispell](https://en.wikipedia.org/wiki/Ispell) and make sure it's on your `PATH`. Claude Code runs the first of the three it finds, in that order, on every platform, including a `.cmd` shim a package manager installs on Windows.
* To check that the program is on your `PATH`, run `aspell --version`, `hunspell --version`, or `ispell -v` in your terminal.

### Turn spell checking on or off

Claude Code reads the [`spellcheck`](/docs/en/settings-reference#spellcheck) setting from three places, and ignores it in a project's `.claude/settings.json` and `.claude/settings.local.json`. Turn it on from whichever one you use:

> [tab] User settings
>
> Add `spellcheck` to `~/.claude/settings.json`. It applies in every project you open, like the rest of your [user settings](/docs/en/settings#where-settings-live):
>
> ```json theme={null}
> {
>   "spellcheck": { "enabled": true }
> }
> ```

> [tab] Command line
>
> Save `spellcheck` in a JSON file, such as `spellcheck.json`:
>
> ```json theme={null}
> {
>   "spellcheck": { "enabled": true }
> }
> ```
>
> Then pass the file to `--settings`. It applies to that session only:
>
> ```bash theme={null}
> claude --settings spellcheck.json
> ```

> [tab] Managed settings
>
> Add `spellcheck` to one of your organization's [managed settings sources](/docs/en/permissions#managed-settings). It applies to every user who receives those settings, and they can't turn it off:
>
> ```json theme={null}
> {
>   "spellcheck": { "enabled": true }
> }
> ```

To check that spell checking is on, type a misspelled word and a space. Claude Code underlines the word. If it doesn't, see [When Claude Code underlines nothing](#when-claude-code-underlines-nothing). To turn spell checking off again, set `enabled` to `false` in the same place, or remove `spellcheck`.

To choose which of the three programs Claude Code runs, which dictionary it uses, or the underline color, add any of these fields next to `enabled`, in the same place:

* `checker`: `aspell`, `hunspell`, or `ispell`.
* `language`: a dictionary name in your checker's form, such as `en_GB`. Claude Code ignores any value that isn't a plain dictionary name, such as a path or a name with spaces, and the checker uses its default dictionary.
* `color`: a color name such as `yellow`, or a `#rrggbb`, `#rgb`, `rgb(r,g,b)`, `ansi256(n)`, or `ansi:<name>` value. Claude Code uses your theme's error color by default and for any value it doesn't recognize.

For example, this `spellcheck` setting runs hunspell with its `en_GB` dictionary and underlines words in yellow:

```json theme={null}
{
  "spellcheck": {
    "enabled": true,
    "checker": "hunspell",
    "language": "en_GB",
    "color": "yellow"
  }
}
```

If more than one of the three places has a `spellcheck` setting, Claude Code uses only one of them: managed settings first, then `--settings`, then user settings. It doesn't combine fields from two places. For example, when `--settings` sets `spellcheck`, a `language` in your user settings has no effect.

### What Claude Code underlines

When [spell checking](#check-spelling-as-you-type) is on and you pause typing, Claude Code underlines the words your spell checker's dictionary doesn't know. It leaves the word you're still typing alone until you move past it. It also skips text that looks like code:

* Commands such as `/help`, `@` mentions, URLs, file paths, and flags such as `--verbose`
* Words with digits, underscores, or a capital letter after the first, and text in backticks

Claude Code also skips Chinese, Japanese, Korean, Thai, Lao, Khmer, and Myanmar text.

Claude Code has no word list of its own: a word is misspelled when your checker says so. To stop Claude Code from underlining a word, add the word to your checker's personal dictionary, following the checker's own documentation. Claude Code picks up the new word after you restart it.

### When Claude Code underlines nothing

Claude Code underlines nothing when it can't keep a checker running:

* No checker is installed, or the one you named in `checker` is missing
* The checker fails twice in a row, at startup or later in the session. Claude Code restarts it after the first failure and stops checking after the second, until you restart Claude Code
* The checker takes more than 15 seconds to answer, three times. Each time, Claude Code leaves the words it was waiting on unmarked; after the third, it stops checking until you restart Claude Code

To find out which of these happened, start `claude --debug` with spell checking on and type a word. Then look for the `[spellcheck]` lines in the debug log at `~/.claude/debug/<session-id>.txt`. One line names the program Claude Code started, or lists the ones it looked for and didn't find. Later lines say why it stopped. A missing-dictionary error there means the checker has no dictionary for your `language` value, or no default one when `language` is unset. Install one, or set `language` to a dictionary you have.

## Invisible characters in prompts

Pasted text can carry Unicode characters that a terminal draws as nothing at all, such as tag characters, bidirectional controls, and zero-width spaces, so a prompt can contain text you never see. To keep copied text from carrying instructions your terminal doesn't draw, Claude Code removes those characters when you press Enter, before sending anything. It cleans both the prompt and the contents of any collapsed [pasted-text reference](/docs/en/terminal-config#paste-large-content) the prompt includes. Claude Code keeps the joiners that Persian and Indic scripts write and the selectors inside emoji sequences.

If Claude Code removed anything, it either sends the cleaned prompt or puts it back for you to review. To tell which, check the notice:

* **`Removed 3 invisible characters from your prompt`**: if the input box is empty, your prompt was sent without those characters. If the prompt is still there, it wasn't sent, so press Enter again.
* **`Removed 3 invisible characters · review your prompt · enter to send`**: nothing was sent. Read the cleaned prompt in the input box, then press Enter to send it as shown.

When you pass a prompt on the command line, as in `claude "fix the login bug"`, Claude Code removes the characters, shows a notice, and sends the cleaned prompt. If the cleaned prompt would begin with `/`, Claude Code puts it in the input box for you to review and send instead.

## Review changes with /diff

Run `/diff` to look over the changes in your working tree without leaving Claude Code. You see the edits Claude has made so far alongside anything else you haven't committed. What `/diff` opens depends on which renderer is active:

* **[Fullscreen rendering](/docs/en/fullscreen)**: the [diff panel](#diff-panel) opens beside the conversation. It stays open and updates while you keep working.
* **Classic renderer**: the [diff dialog](#diff-dialog) opens above the prompt, and you close it when you're done reading.

The panel and the dialog both come from `cc-plugin-diff`, one of the [mods built into Claude Code](/docs/en/plugins/mods/overview#mods-built-into-claude-code). If you disable that mod in `/plugin`, `/diff` opens Claude Code's earlier panel and [diff viewer](/docs/en/keybindings#diff-actions) instead.

In the changes `/diff` reads from git, a submodule appears as a single entry, and only when the commit it points to changes; edits to files inside the submodule don't appear there. The panel and the dialog also offer a view of each turn's edits once Claude has edited files. These turn views come from Claude's file edits rather than from git, so a change Claude makes through a shell command appears only under `Current`, the working-tree view.

### Diff panel

The diff panel lists the changed files with their added and removed line counts, and shows each file's diff under the list. Claude Code refreshes it each time Claude edits a file or runs a shell command. To close the panel, run `/diff` again or click the `✕` in its header.

To use the panel you need:

* [Fullscreen rendering](/docs/en/fullscreen)
* A git repository
* A terminal at least 110 columns wide
* Claude Code v2.1.287 or later

The panel also opens on its own once Claude starts editing files, if your terminal is at least 144 columns wide. After you've opened it yourself with `/diff`, later sessions open it as soon as Claude edits a file in any terminal wide enough to fit it. Close the panel and it stays closed, in this session and later ones, until you run `/diff` again.

While the panel is open, you can:

* **Jump to a file**: click its row in the list. Scroll the panel with the mouse wheel. When the file list itself is too long to fit, scroll it with `Alt+Up` and `Alt+Down`, or `Ctrl+Up` and `Ctrl+Down`.
* **Ask Claude about a file's changes**: in the [`Current` view](#diff-dialog), click the `ask` button at the right of the file's name above its diff. Your next prompt includes that file's diff, and the button reads `asked ✓` until you send that prompt. If you ask about another file, that file's diff replaces the first.
* **Show one turn's edits**: click the `source` picker in the panel's header, then choose a turn with `Up` and `Down` and press `Enter`. Turns are labeled `T1`, `T2`, and so on. The picker appears once Claude has edited files, and `Current` returns you to the working tree.
* **Show the files the panel leaves out**: the list skips test files and generated files, and collapses changes from before this session into one line at the bottom. Click either count line to expand it.
* **Change what the panel compares against**: press `Ctrl+X B` to cycle from this session's changes, to your uncommitted changes as one list, to everything since your branch split from the default branch. Claude Code remembers the choice for each repository.

To rebind the keys that scroll the file list or change the comparison, see [Diff panel actions](/docs/en/keybindings#diff-panel-actions).

During an unfinished merge, rebase, cherry-pick, or revert, the panel keeps showing the changes it last read from git, so it doesn't fill with the operation's incoming changes. It updates at its first refresh after the operation ends, for example when Claude next edits a file.

### Diff dialog

The diff dialog opens as a bordered block above the prompt and lists your changed files with their added and removed line counts. It compares them against `HEAD`, or against whatever you last [chose in the diff panel](#diff-panel) for this repository.

Once Claude has edited files, a `source` picker appears above the list. It offers one turn view, labeled `T1`, `T2`, and so on, for each of your prompts that led Claude to edit files. A turn view shows only that turn's edits, and `Current` returns you to the working tree.

Use these keys in the dialog:

* **Up and Down**: select a file.
* **Enter**: open the selected file's diff. Scroll it with Up and Down, or PageUp and PageDown.
* **Esc**: return from a file's diff to the list, or close the dialog from the list.
* **Tab**: move to the `source` picker, then choose the `Current` view or a turn view with Up and Down and press Enter. In a file's diff in the `Current` view, press Tab until the `ask` button is highlighted. Press Enter to attach that file's diff to your next prompt.

## Side questions with /btw

Use `/btw` to ask a question about your current work without adding to the conversation history.

```
/btw what was the name of that config file again?
```

Claude sees what's already in the conversation: your messages, its replies, and the tool results it has gathered. You can ask about code Claude has already read, decisions it made earlier, or anything else from the session. In the terminal's dismissible overlay for a local session, Claude also sees your newest 20 `/btw` exchanges until you clear them or exit Claude Code.

For the VS Code extension, see [Side questions in VS Code](#side-questions-in-vs-code).

* **Available while Claude is working**: you can run `/btw` while Claude is processing a response. The side question runs independently and doesn't interrupt the main turn. It sees everything in the conversation so far, except the reply Claude is still writing.
* **No tool access**: side questions answer only from what is already in context.
* **Single response**: there are no follow-up turns in the overlay. To continue the thread, ask another `/btw` question. To continue with full tool access in a local session, press `f` to fork this question and answer into a [background subagent](/docs/en/sub-agents#fork-the-current-conversation).
* **Low cost**: while the conversation's [prompt cache](/docs/en/prompt-caching) is warm, a side question in the overlay about the main conversation costs little beyond the answer itself.

In the overlay, your five newest earlier side questions appear as a dimmed list above the current answer, with a count of any older ones.

To return to the overlay after dismissing it, run `/btw` with no question. The overlay reopens on your most recent exchange.

Once the answer appears, the overlay accepts these keys.

| Key | Action |
| :- | :- |
| `Space`, `Enter`, `Escape` | Dismiss the answer and return to the prompt |
| `Up` / `Down` | Scroll the answer |
| `Shift+Left` / `Shift+Right` | Step between this answer and your earlier `/btw` answers. `Shift+Left` moves to older answers and `Shift+Right` returns toward the current one. `[` and `]` do the same, for terminals that don't report `Shift` with arrow keys. `Tab` / `Shift+Tab` cycle through the same answers. Requires Claude Code v2.1.257 or later |
| `c` | Copy the answer to your clipboard as raw Markdown. Use this instead of mouse selection, which captures the hard-wrapped terminal rendering rather than the source text |
| `f` | Start a [forked subagent](/docs/en/sub-agents#fork-the-current-conversation) that inherits the parent conversation plus this question and answer, so it can continue with full tool access. You stay in the current session and find the fork in the [panel below your prompt](/docs/en/sub-agents#observe-and-steer-running-forks). Available in local sessions only |
| `x` | Clear the list of earlier `/btw` exchanges shown above the current answer |

With the overlay open in an attached [background session](/docs/en/agent-view#attach-to-a-session), press `Left` to detach and return to agent view. The side question keeps running while you're away. The next time you attach to the session, the overlay reopens with the side question, or with its answer. Before v2.1.257, `Left` didn't detach there.

`/btw` sees your full conversation, or the [subagent transcript you have open](#ask-btw-about-a-subagent), but has no tools. A [subagent](/docs/en/sub-agents) has tools and starts from the prompt it receives. A [fork](/docs/en/sub-agents#fork-the-current-conversation) starts from a copy of this conversation. Use `/btw` to ask about what Claude already knows from this session; use a subagent to go find out something new.

### Ask /btw about a subagent

With a [subagent's transcript open](/docs/en/sub-agents#observe-and-steer-running-forks), Claude answers `/btw` from that transcript instead of the main conversation, so you can ask what the subagent did. A later `/btw` from that transcript sees only the side questions you asked from it. Requires Claude Code v2.1.314 or later.

From an [agent team](/docs/en/agent-teams) teammate's transcript, Claude answers from the main conversation.

### Side questions in VS Code

In the [VS Code extension](/docs/en/vs-code-guide#work-with-responses)'s chat panel, `/btw` opens a side question panel rather than an overlay, and you ask follow-up questions there. You need the extension at v2.1.227 or later.

Your side questions form a thread. The thread survives window reloads. Claude Code keeps the newest 20 exchanges and expires stored threads on the [`cleanupPeriodDays`](/docs/en/settings-reference#cleanupperioddays) schedule, as long as Claude Code can [safely determine the retention period](/docs/en/claude-directory#cleaned-up-automatically). To clear a thread, click the trash icon in the side question panel.

## Task list

The task list is Claude's to-do checklist: items Claude created to plan multi-step work, with indicators showing what's pending, in progress, or complete. It's separate from the background-task view. To see running shells and subagents, use [`/tasks`](/docs/en/commands#all-commands) instead.

The list fills only in sessions that have the [task-tracking tools](/docs/en/tools-reference#task-tool-availability). To turn them on in a session that doesn't have them by default, start Claude Code with `CLAUDE_CODE_ENABLE_TODO_TOOLS=1` set. When the session has the tools, the task list works as follows:

* Press `Ctrl+T` to toggle the task list view. The display shows up to five tasks at a time. When Claude hasn't created any checklist items yet, the toggle has no visible effect because there's nothing to display
* If you leave the list expanded, Claude Code restores the expanded view the next time you launch into a session that still has tasks, such as with `--resume` or `--continue`
* To see all tasks or clear them, ask Claude directly: "show me all tasks" or "clear all tasks"
* Tasks persist across context compactions, helping Claude stay organized on larger projects
* To share a task list across sessions, set `CLAUDE_CODE_TASK_LIST_ID` to use a named directory in `~/.claude/tasks/`: `CLAUDE_CODE_TASK_LIST_ID=my-project claude`

## Session recap

When you return to the terminal after stepping away, Claude Code shows a one-line recap of what happened in the session so far. The recap generates in the background once at least three minutes have passed since the last completed turn and the terminal is unfocused, so it's ready when you switch back. Recaps only appear once the session has at least three turns, and never twice in a row.

Run `/recap` to generate a summary on demand. It runs only when you ask for it yourself. When it arrives in a message relayed from a Slack, Teams, or project thread, you get a [notice](/docs/en/errors#recap-only-runs-when-you-ask-for-it-yourself) instead of a recap. You also get the notice when `/recap` arrives in a prompt a cloud scheduled task sent.

Session recap is on by default for every plan and provider. To turn automatic recaps off, open `/config` and turn off **Session recap**. The automatic recap never appears in non-interactive mode. Claude Code caps both automatic recaps and `/recap` output at 400 characters.

## Keep working briefly past a usage limit

If you reach your claude.ai plan's 5-hour [usage limit](/docs/en/errors#youve-hit-your-session-limit) partway through a task, Claude can keep working briefly to reach a stopping point. That work runs on a wrap-up allowance and counts toward your weekly limit.

While Claude uses the allowance, a line under the prompt starts like this:

```text theme={null}
Usage limit reached · wrapping up · limit resets 3:45pm · clau.de/wrap-up
```

To keep working after the allowance ends, run [`/usage-credits`](/docs/en/costs#add-usage-credits-to-your-subscription) at the Claude Code prompt, or [wait for the reset](#wait-for-a-usage-limit-to-reset). For who is eligible and how often the allowance applies, see [Claude Code Wrap-Up Allowance](https://support.claude.com/en/articles/17040437-claude-code-wrap-up-allowance) in the Help Center.

## Wait for a usage limit to reset

When a claude.ai [usage limit](/docs/en/errors#youve-hit-your-session-limit) stops Claude mid-task, Claude Code waits in the open session and continues the task on its own after the limit resets. Automatic continue is on by default in interactive sessions signed in with a claude.ai subscription. Requires Claude Code v2.1.234 or later.

While Claude Code waits, the lines at the bottom of the session show when your limit resets and when Claude will continue:

```text theme={null}
Usage limit reached · limit resets 3:45pm
Continuing automatically at 3:45pm · esc to cancel
```

Either line can carry more after these words, such as a help link on the first or `/usage-credits to continue now` on the second.

Keep the session open. What happens next depends on how the wait ends:

* **At the reset**: the second line changes to `Continuing shortly · esc to cancel`. Then `Usage limit reset · Continuing automatically` appears in the conversation, and Claude Code prompts Claude to pick the task up where it stopped.
* **After your computer slept**: if it slept for more than about 30 minutes and the limit reset while it slept, the first line reads `Your usage limit has reset`. Press `Enter` to continue. After a shorter sleep, or one that ended before the reset, Claude Code continues on its own.
* **Early**: when you finish adding [usage credits](/docs/en/costs#add-usage-credits-to-your-subscription) with `/usage-credits`, sign back in after `/upgrade`, or switch models with `/model` during the wait, Claude Code checks whether usage is available again and continues right away if it is. It doesn't check after an upgrade or purchase you make in a browser on your own. Under [`opusplan`](/docs/en/model-config#opusplan-model-setting) and other model settings that run plan mode on a different model, Claude Code waits for the reset instead.

In the continued task, Claude Code still asks for [permissions](/docs/en/permissions) as usual, so the task can stop on a prompt while you're away. If the task hits the limit again, the wait starts again.

After three automatic continuations, automatic continue stops and the `Automatic continue stopped after repeated usage-limit hits` notification appears. Run `/rate-limit-options` to choose what to do next. When you send another prompt, or pick a wait from that menu, the count starts over. Automatic continue also stops after three continuations for a [`/goal`](/docs/en/goal) or [session-scoped scheduled task](/docs/en/scheduled-tasks) that runs through several reset windows.

### Cancel the wait

To cancel the wait for a usage limit reset, press `Esc` at an empty prompt or press `Ctrl+C`. You can also run [`/rate-limit-options`](/docs/en/commands#all-commands) and pick **Don't continue automatically**. Claude Code confirms with a line that starts `Automatic continue cancelled`.

After a cancel, nothing continues until you send a prompt or pick the row that starts **Wait here, then continue automatically** from `/rate-limit-options` again. Claude Code doesn't start a wait on its own again for that reset window; the next reset window starts fresh.

The wait also ends without continuing the task in these cases:

* **You send a prompt**: Claude Code sends your prompt instead of waiting. If your prompt hits the limit too, it stays in the conversation and Claude Code starts the wait again.
* **You exit Claude Code**: the wait doesn't restart when you resume the session.
* **The conversation changes hands**: you switch accounts with `/login`, clear or rewind the conversation, `/resume` another session, pull one with `/teleport`, relaunch with `/tui` or [`/restart`](/docs/en/commands#all-commands), or move the session to Claude Desktop, a background session, or the cloud.
* **The setting turns off, or the reset moves past 24 hours**: this ends only a wait Claude Code started on its own. A wait you picked from `/rate-limit-options` keeps counting down.
* **The continuation is blocked**: a [`UserPromptSubmit` hook](/docs/en/hooks#userpromptsubmit) that blocks the continuation prompt, or a failure before it reaches the model, ends the wait. Claude Code tells you the continuation didn't run. Send a prompt to continue.

### Start a wait yourself

Claude Code doesn't start the wait on its own in these cases:

* **Remote Control and agent team teammate sessions**: a person at that terminal can still start one.
* **A reset more than 24 hours away**: a weekly limit can reset days out.
* **An Opus or Sonnet limit while you run a model outside that family**: your next turn may not hit that limit. [`opusplan`](/docs/en/model-config#opusplan-model-setting) and other model settings that run plan mode on the limited family don't get this exception.

In those cases, and whenever automatic continue is off, Claude Code opens the usage-limit options menu once per reset window when you hit a limit at your own terminal. Pick the row that starts **Wait here, then continue automatically** to start the wait. In a [Remote Control](/docs/en/remote-control) or [agent team](/docs/en/agent-teams) teammate session, run `/rate-limit-options` yourself to open the menu.

Claude Code doesn't offer the wait at all in these cases:

* **Background sessions and `-p` runs**: the menu row isn't available.
* **API keys, cloud providers, and usage-based billing**: usage there is metered per request.
* **An [LLM gateway](/docs/en/llm-gateway#subscriptions-and-gateways) without a saved claude.ai login**: Claude Code offers the wait only while a saved claude.ai login is the active credential.

### Turn automatic continue off

In `/config`, turn off **Continue automatically at usage limit**, or set [`autoContinueAtUsageLimit`](/docs/en/settings-reference#autocontinueatusagelimit) to `false` in your user settings. `/config autoContinueAtUsageLimit=false` also works, including with `-p`, but the `key=value` form can't turn it back on, because the setting grants unattended execution.

## PR review status

When working on a branch with an open pull request, Claude Code displays a clickable PR link in the footer, such as "PR #446". The link has a colored underline indicating the review state:

* Green: approved
* Yellow: pending review
* Red: changes requested
* Gray: draft

The badge disappears once the pull request merges or closes.

`Cmd+click` (macOS) or `Ctrl+click` (Windows/Linux) the link to open the pull request in your browser.

The status refreshes as soon as a `git push`, or a `gh pr` command that changes the pull request, such as `gh pr create` or `gh pr merge`, succeeds in the session.

Claude Code renders the badge as a hyperlink even when it can't detect hyperlink support in your terminal, which commonly happens over SSH or in tmux. Set [`FORCE_HYPERLINK=0`](/docs/en/env-vars) to render the badge as plain text.

When you set [`CLAUDE_CODE_DISABLE_NONESSENTIAL_TRAFFIC`](/docs/en/env-vars), Claude Code doesn't check pull request or merge request status.

> [!NOTE]
>
> PR status for GitHub repositories needs a GitHub token. Claude Code finds one based on the remote's host:
>
> * **github.com**: `GH_TOKEN` or `GITHUB_TOKEN`, or the token saved by `gh auth login`. Without one, the footer shows `install gh for PR status` when the `gh` CLI isn't installed, or `gh auth login for PR status` when it is
> * **A GitHub Enterprise host set as `GH_HOST`**: `GH_ENTERPRISE_TOKEN` or `GITHUB_ENTERPRISE_TOKEN`, or the token saved by `gh auth login --hostname <host>`. Without one, the footer shows the same hints
> * **Any other GitHub host**: the token saved by `gh auth login --hostname <host>`. Without one, Claude Code shows no badge and no hint

### GitLab merge requests

When you work on a branch with an open GitLab merge request, Claude Code shows a clickable `MR !N` badge in the footer slot that otherwise holds the GitHub PR link. The colored underline shows the merge request's state:

* Green: GitLab reports the merge request as mergeable
* Yellow: any other open state
* Gray: draft

The badge disappears once the merge request merges or closes.

It refreshes as soon as a `git push`, or a `glab mr` command that changes the merge request, such as `glab mr create` or `glab mr merge`, succeeds in the session.

To get the badge, you need:

* Claude Code v2.1.234 or later
* A repository remote that points at your GitLab host, either gitlab.com or a self-managed instance
* The [`glab` CLI](https://gitlab.com/gitlab-org/cli) on your `PATH`, authenticated with `glab auth login`

Claude Code ignores `glab`'s token environment variables, such as `GITLAB_TOKEN`, when it checks status, so you get no badge from an exported token alone. Claude Code also looks for `glab` and for its login once per session, so restart Claude Code after you install `glab` or run `glab auth login`.

## Issue reference links

When Claude mentions an issue as `owner/repo#123`, you can click the reference to open it, as long as your terminal supports hyperlinks. If Claude Code doesn't detect hyperlink support in your terminal, set [`FORCE_HYPERLINK`](/docs/en/env-vars) to `1` to turn the links on, or to `0` to keep references as plain text.

You get a link only for the two-part `owner/repo#123` form. These stay plain text:

* A bare `#123`
* A nested GitLab path such as `group/subgroup/project#123`
* Any reference inside a code span or code block
* Any reference in a reply longer than about 1,000 lines or 100,000 characters

Claude Code builds the link for the host of the repository it identifies from your git remote, not for the repository the reference names:

| Your repository's host | Where `owner/repo#123` links |
| :- | :- |
| github.com or a GitHub Enterprise host | `https://<host>/owner/repo/issues/123` |
| gitlab.com | `https://gitlab.com/owner/repo/-/issues/123` |
| bitbucket.org, codeberg.org, or gitea.com | No link; the reference stays plain text |

## See also

* [Skills](/docs/en/skills) - Custom prompts and workflows
* [Checkpointing](/docs/en/checkpointing) - Rewind Claude's edits and restore previous states
* [CLI reference](/docs/en/cli-reference) - Command-line flags and options
* [Settings](/docs/en/settings) - Configuration options
* [Memory management](/docs/en/memory) - Managing CLAUDE.md files