# Customize keyboard shortcuts
Source: https://code.claude.com/docs/en/keybindings

Customize keyboard shortcuts in Claude Code with a keybindings configuration file.

Claude Code supports customizable keyboard shortcuts. Run `/keybindings` to create or open your configuration file at `~/.claude/keybindings.json`.

## Configuration file

The keybindings configuration file is an object with a `bindings` array. Each block specifies a context and a map of keystrokes to actions.

> [!NOTE]
>
> Changes to the keybindings file are automatically detected and applied without restarting Claude Code.

| Field | Description |
| :- | :- |
| `$schema` | Optional JSON Schema URL for editor autocompletion |
| `$docs` | Optional documentation URL |
| `bindings` | Array of binding blocks by context |

This example binds `Ctrl+E` to open an external editor in the chat context, and unbinds `Ctrl+S`:

```json theme={null}
{
  "$schema": "https://www.schemastore.org/claude-code-keybindings.json",
  "$docs": "https://code.claude.com/docs/en/keybindings",
  "bindings": [
    {
      "context": "Chat",
      "bindings": {
        "ctrl+e": "chat:externalEditor",
        "ctrl+s": null
      }
    }
  ]
}
```

## Contexts

Each binding block specifies a **context** where the bindings apply:

| Context | Description |
| :- | :- |
| `Global` | Applies everywhere in the app |
| `Chat` | Main chat input area |
| `Autocomplete` | Autocomplete menu is open |
| `Settings` | Settings menu |
| `Confirmation` | Permission and confirmation dialogs |
| `Tabs` | Tab navigation components |
| `PermissionPrompt` | Permission prompt you can [report as unwanted](#permission-actions), or a [`Blocked by auto mode` prompt](/docs/en/auto-mode-config#review-denials) |
| `Help` | Help menu is visible |
| `Transcript` | Transcript viewer |
| `HistorySearch` | History search mode (Ctrl+R) |
| `Task` | A task is running in the foreground |
| `ThemePicker` | Theme picker dialog |
| `Attachments` | Image attachment navigation in select dialogs |
| `Footer` | Footer indicator navigation (tasks, teams, diff, artifacts) |
| `MessageSelector` | Rewind and summarize dialog message selection |
| `DiffDialog` | [Diff viewer](#diff-actions) navigation |
| `DiffPanel` | The [diff panel](/docs/en/interactive-mode#diff-panel) is open |
| `ModelPicker` | Model picker effort level |
| `EffortSlider` | Effort slider opened by `/effort` |
| `Select` | Generic select/list components |
| `Plugin` | Plugin dialog (browse, discover, manage) |
| `AbovePrompt` | The [band above the prompt](#above-prompt-actions), or a button in it, has keyboard focus |
| `AbovePromptInput` | An input field in the band above the prompt or in a mod's pane has keyboard focus |
| `AbovePromptSelect` | A select in the band above the prompt or in a mod's pane has keyboard focus |
| `Pane` | A pane drawn by a [mod](/docs/en/plugins/mods/interface#know-which-keys-your-mod-can-receive) has keyboard focus |
| `PaneField` | An input field or select in a mod's pane has keyboard focus |
| `Agents` | [Agent view](/docs/en/agent-view) (`claude agents`) |
| `Scroll` | Conversation scrolling and text selection in fullscreen mode |

Before v2.1.205, a `Doctor` context and a `doctor:fix` action existed for the `/doctor` diagnostics screen.

## Available actions

Actions follow a `namespace:action` format, such as `chat:submit` to send a message or `app:toggleTodos` to show the task list. Each context has specific actions available.

### App actions

Actions available in the `Global` context:

| Action | Default | Description |
| :- | :- | :- |
| `app:interrupt` | Ctrl+C | Cancel current operation |
| `app:exit` | Ctrl+D | Exit Claude Code. Press twice within 800ms to confirm |
| `app:redraw` | (unbound) | Force terminal redraw |
| `app:toggleTodos` | Ctrl+T | Toggle visibility of Claude's to-do checklist. This is not the [`/tasks`](/docs/en/commands#all-commands) background-task view |
| `app:toggleTranscript` | Ctrl+O | Toggle verbose transcript |
| `app:openArtifact` | Ctrl+] | Reopen the session's most recent [artifact](/docs/en/artifacts#create-an-artifact) |

### History actions

Actions for navigating command history:

| Action | Default | Description |
| :- | :- | :- |
| `history:search` | Ctrl+R | Open history search |
| `history:previous` | Up | Previous history item |
| `history:next` | Down | Next history item |

### Chat actions

Actions available in the `Chat` context:

| Action | Default | Description |
| :- | :- | :- |
| `chat:cancel` | Escape | Cancel current input |
| `chat:clearInput` | Ctrl+L | Force a full screen redraw, preserving input and conversation |
| `chat:clearScreen` | Cmd+K | Same as `chat:clearInput`. See [Clear the conversation](/docs/en/fullscreen#clear-the-conversation) for how Cmd+K behaves on iTerm2 |
| `chat:killAgents` | Ctrl+X Ctrl+K | Stop all running [background subagents](/docs/en/sub-agents#run-subagents-in-foreground-or-background) in this session and turn off [artifact auto-replies](/docs/en/artifacts#let-claude-reply-to-comments-on-its-own) for the rest of it. Press the shortcut twice within 3 seconds to confirm. You can press it while a background subagent's permission prompt is open |
| `chat:cycleMode` | Shift+Tab | Cycle permission modes |
| `chat:modelPicker` | Meta+P | Open model picker |
| `chat:increaseEffort` | Shift+Up, Ctrl+X =, Ctrl+X Ctrl+= | Move to the next higher effort level for the current session. See the [shortcut requirements](/docs/en/model-config#change-the-effort-level-with-keyboard-shortcuts) |
| `chat:decreaseEffort` | Shift+Down, Ctrl+X -, Ctrl+X Ctrl+-, Ctrl+X Ctrl+\_ | Move to the next lower effort level for the current session. See the [shortcut requirements](/docs/en/model-config#change-the-effort-level-with-keyboard-shortcuts) |
| `chat:fastMode` | Meta+O | Toggle fast mode |
| `chat:thinkingToggle` | Meta+T | Toggle extended thinking |
| `chat:workflowKeywordToggle` | Meta+W | Dismiss or restore the [`ultracode` keyword](/docs/en/workflows#dismiss-or-turn-off-the-keyword) in the current prompt |
| `chat:submit` | Enter | Submit message |
| `chat:queueSubmit` | Ctrl+X Enter | Submit the message, marked to wait its turn: while Claude is working, Claude Code [queues it](/docs/en/interactive-mode#queue-messages-while-claude-works) and never interrupts the turn. Unlike `chat:submit`, it submits the draft even while an autocomplete suggestion is highlighted. Requires v2.1.247 or later |
| `chat:sendNow` | Ctrl+Enter, Ctrl+X Ctrl+S | Send your [queued messages](/docs/en/interactive-mode#queue-messages-while-claude-works), and your draft with them, right away. [When Claude Code sends what you queued](/docs/en/interactive-mode#when-claude-code-sends-what-you-queued) covers what happens to the turn Claude is working on. When nothing is running, the key submits the draft, and in [shell mode](/docs/en/interactive-mode#shell-mode-with-prefix) it only queues the command. Terminals that don't report extended keys deliver `Ctrl+Enter` as plain `Enter`, so `Ctrl+X Ctrl+S` is the binding that works in any terminal. Requires v2.1.275 or later |
| `chat:newline` | Ctrl+J | Insert a newline without submitting |
| `chat:undo` | Ctrl+\_, Ctrl+Shift+- | Undo last action |
| `chat:externalEditor` | Ctrl+G, Ctrl+X Ctrl+E | Open in external editor. The [agent view dispatch input](/docs/en/agent-view#keyboard-shortcuts) follows this action's single-keystroke bindings too |
| `chat:stash` | Ctrl+S | Stash current prompt |
| `chat:imagePaste` | Ctrl+V (Alt+V on Windows and WSL) | Paste image from clipboard. On WSL, both shortcuts are bound by default |
| `command:<name>` | (unbound) | Run the [command](/docs/en/commands) `/<name>`. For example, `"meta+g": "command:compact"` in a `Chat` block makes `Meta+G` run `/compact` |

### Autocomplete actions

Actions available in the `Autocomplete` context:

| Action | Default | Description |
| :- | :- | :- |
| `autocomplete:accept` | Tab | Accept suggestion |
| `autocomplete:dismiss` | Escape | Dismiss menu |
| `autocomplete:previous` | Up | Previous suggestion |
| `autocomplete:next` | Down | Next suggestion |

### Confirmation actions

Actions available in the `Confirmation` context:

| Action | Default | Description |
| :- | :- | :- |
| `confirm:yes` | Enter | Confirm action |
| `confirm:no` | Escape | Decline action |
| `confirm:previous` | Up | Previous option |
| `confirm:next` | Down | Next option |
| `confirm:nextField` | Tab | In the `/fast` dialog, turn fast mode on or off |
| `confirm:previousField` | (unbound) | Claude Code doesn't respond to this action, and a `keybindings.json` that names it remains valid |
| `confirm:toggle` | Space | Toggle selection |
| `confirm:cycleMode` | Shift+Tab | On a file permission prompt, closes an open [comment field](/docs/en/permissions#add-a-comment-when-you-answer-a-permission-prompt). With no field open, selects the option that allows the action for the rest of the session, when the permission prompt offers that option |

Before v2.1.257, a `confirm:toggleExplanation` action, bound to `Ctrl+E` by default, showed a model-generated explanation of the command on Bash and PowerShell permission prompts.

Dialogs use `confirm:yes` and `confirm:no` to accept and cancel even when they don't ask a yes-or-no question. If you bind a bare letter such as `y` or `n` in this context, the letter also acts on dialogs that never show it as a key. A dialog that shows `y` and `n` as its keys reads those letters itself and needs no binding.

In most dialogs, pressing `Ctrl+C` or `Ctrl+D` twice closes the dialog instead of exiting Claude Code. The hint after the first press says whether the second press closes the dialog or exits. Both keys are [reserved](#reserved-shortcuts) and can't be rebound.

This example binds `y` to `confirm:yes` and `n` to `confirm:no`:

```json theme={null}
{
  "bindings": [
    {
      "context": "Confirmation",
      "bindings": {
        "y": "confirm:yes",
        "n": "confirm:no"
      }
    }
  ]
}
```

With these bindings, `y` and `n` still type as letters while a [text field](#text-fields) has focus.

Before v2.1.280, `y` was also bound to `confirm:yes` and `n` to `confirm:no` by default. If you created your `keybindings.json` with `/keybindings` before v2.1.280, the file lists both bindings and they stay in effect until you delete those two lines.

### Permission actions

Actions for permission dialogs:

| Action | Default | Description |
| :- | :- | :- |
| `permission:toggleDebug` | (unbound) | Claude Code doesn't respond to this action, and a `keybindings.json` that names it remains valid |
| `permissionPrompt:reportUnwanted` | Ctrl+X R, Ctrl+X Ctrl+R | Report a permission prompt as unwanted when it shows the `report unwanted prompt` hint. The prompt still waits for your answer. To rebind this action, use the `PermissionPrompt` context and only letter keys, with Ctrl or Alt on the first key. Requires v2.1.335 or later. The Ctrl+X Ctrl+R default requires v2.1.337 or later |
| `permissionPrompt:allowBlocked` | Ctrl+X Y | Allow the command shown in a [`Blocked by auto mode` prompt](/docs/en/auto-mode-config#review-denials). When the prompt offers `always allow` or `allow for this session`, this action chooses that option. To rebind this action, use the `PermissionPrompt` context, with Ctrl or Alt on the first key. Requires v2.1.345 or later |
| `permissionPrompt:allowBlockedOnce` | Ctrl+X O | Choose the `allow once` option for the command shown in a `Blocked by auto mode` prompt. To rebind this action, use the `PermissionPrompt` context, with Ctrl or Alt on the first key. Requires v2.1.345 or later |

### Transcript actions

Actions available in the `Transcript` context:

| Action | Default | Description |
| :- | :- | :- |
| `transcript:toggleShowAll` | Ctrl+E | Toggle show all content |
| `transcript:exit` | q, Ctrl+C, Escape | Exit transcript view |

`transcript:toggleShowAll` applies in the classic renderer only; in [fullscreen rendering](/docs/en/fullscreen), the transcript viewer doesn't offer a show-all toggle.

### History search actions

Actions available in the `HistorySearch` context:

| Action | Default | Description |
| :- | :- | :- |
| `historySearch:next` | Ctrl+R | Next match |
| `historySearch:accept` | Escape, Tab | Accept selection |
| `historySearch:cancel` | Ctrl+C | Cancel search |
| `historySearch:execute` | Enter | Execute selected command |
| `historySearch:cycleScope` | Ctrl+S | Cycle scope: session, project, everywhere |

`historySearch:accept`, `historySearch:cancel`, and `historySearch:execute` take effect only in the classic renderer's inline search. That search covers prompts from all projects. `historySearch:cycleScope` takes effect only in [fullscreen rendering](/docs/en/fullscreen), where `Ctrl+R` opens a search dialog instead and `Ctrl+S` cycles its scope. In the dialog, `Enter` or `Tab` places the highlighted match in the prompt input and `Esc` cancels.

### Task actions

Actions available in the `Task` context:

| Action | Default | Description |
| :- | :- | :- |
| `task:background` | Ctrl+B, Ctrl+X Ctrl+B | Background current task |

### Theme actions

Actions available in the `ThemePicker` context:

| Action | Default | Description |
| :- | :- | :- |
| `theme:toggleSyntaxHighlighting` | Ctrl+T | Toggle syntax highlighting |
| `theme:editCustom` | Ctrl+E | Edit the highlighted [custom theme](/docs/en/terminal-config#create-a-custom-theme) |

### Help actions

Actions available in the `Help` context:

| Action | Default | Description |
| :- | :- | :- |
| `help:dismiss` | Escape | Close help menu |

### Tabs actions

Actions available in the `Tabs` context:

| Action | Default | Description |
| :- | :- | :- |
| `tabs:next` | Tab, Right | Next tab |
| `tabs:previous` | Shift+Tab, Left | Previous tab |

In a tabbed dialog, `tabs:next` and `tabs:previous` switch tabs while the tab row has focus. In some dialogs, such as `/help` and `/sandbox`, the tab-switching keys also work from inside the tab's content.

`Up` and `Down` move focus between the tab row and the tab's content, and a list in the content responds to keys only while it has focus.

### Attachments actions

Actions available in the `Attachments` context:

| Action | Default | Description |
| :- | :- | :- |
| `attachments:next` | Right | Next attachment |
| `attachments:previous` | Left | Previous attachment |
| `attachments:remove` | Backspace, Delete | Remove selected attachment |
| `attachments:exit` | Down, Escape | Exit attachment navigation |

### Footer actions

Actions available in the `Footer` context:

| Action | Default | Description |
| :- | :- | :- |
| `footer:next` | Right | Next footer item |
| `footer:previous` | Left | Previous footer item |
| `footer:up` | Up, Ctrl+P | Navigate up in footer (deselects at top) |
| `footer:down` | Down, Ctrl+N | Navigate down in footer |
| `footer:openSelected` | Enter | Open selected footer item |
| `footer:clearSelection` | Escape | Clear footer selection |
| `footer:close` | x | Stop the selected [agent](/docs/en/sub-agents#observe-and-steer-running-forks) or [workflow](/docs/en/workflows#manage-runs), or dismiss its row if it's no longer running |
| `footer:dismiss` | (unbound) | Binding a key to this action has no effect, and a `keybindings.json` that names it remains valid. Before v2.1.281, Backspace and Delete were bound to it and dismissed the selected artifact link from the footer. |

While a footer item is selected, such as a row in the agent panel below the prompt, `Enter` opens it even when you rebind `Enter` in the `Chat` context to `chat:queueSubmit` or `chat:newline`.

`Chat` bindings on keys the `Footer` context doesn't bind, such as `Shift+Tab` for `chat:cycleMode`, keep working while an item is selected.

### Message selector actions

In the message list of the [rewind menu](/docs/en/checkpointing), you move through messages and pick one with the [Select actions](#select-actions) and their default keys. Your `Select` bindings for those actions apply there too. The `MessageSelector` context has no actions or default bindings of its own. Use it to change a key for this list alone, by binding a Select action such as `select:accept` in a `MessageSelector` block.

This example binds `o` to pick the highlighted message in the rewind menu, without changing any other list:

```json theme={null}
{
  "bindings": [
    {
      "context": "MessageSelector",
      "bindings": {
        "o": "select:accept"
      }
    }
  ]
}
```

Before v2.1.283, this list ignored `Select` bindings and had its own actions: `messageSelector:up`, `messageSelector:down`, `messageSelector:top`, `messageSelector:bottom`, and `messageSelector:select`. If your `keybindings.json` binds one of those names, the binding keeps working in this list as the Select action that does the same thing. `Home` and `End` jump to either end of the list; before v2.1.283, keys such as `Shift+K` and `Shift+J` did that by default.

### Diff actions

These actions reach only Claude Code's earlier diff viewer, which `/diff` opens outside [fullscreen rendering](/docs/en/fullscreen) after you disable the [`cc-plugin-diff` mod](/docs/en/plugins/mods/overview#mods-built-into-claude-code) in `/plugin`. While that mod is enabled, `/diff` opens the [diff dialog](/docs/en/interactive-mode#diff-dialog) instead.

Actions available in the `DiffDialog` context:

| Action | Default | Description |
| :- | :- | :- |
| `diff:dismiss` | Escape | Close diff viewer; from the detail view, returns to the file list instead |
| `diff:previousSource` | Left | Previous diff source |
| `diff:nextSource` | Right | Next diff source |
| `diff:previousFile` | Up, K | Previous file in the file list; scroll up one line in the detail view |
| `diff:nextFile` | Down, J | Next file in the file list; scroll down one line in the detail view |
| `diff:back` | (unbound) | Go back in diff viewer. Escape performs the back action via `diff:dismiss`. The previous default of Left in the detail view was removed in v2.1.203 |

The file list also responds to the [Select actions](#select-actions), through their default keys and your `Select` bindings. `select:previous` and `select:next` move to the previous and next file, and `Enter` opens the selected file's diff through `select:accept`. To change one of those keys for the file list alone, bind the Select action in a `DiffDialog` block.

Before v2.1.283, the file list ignored `Select` bindings, and `Enter` opened the selected file's diff through a separate `diff:viewDetails` action. If your `keybindings.json` binds `diff:viewDetails`, the binding keeps working in the file list as `select:accept`.

The diff detail view also binds pager-style keys to the standard [scroll actions](#scroll-actions). These bindings are part of the `DiffDialog` context and apply only in the detail view; the `Scroll` context defaults listed under [Scroll actions](#scroll-actions) are unchanged.

| Action | Default | Description |
| :- | :- | :- |
| `scroll:pageUp` | PageUp | Scroll up half a viewport |
| `scroll:pageDown` | PageDown | Scroll down half a viewport |
| `scroll:fullPageUp` | Shift+Space, B | Scroll up a full viewport |
| `scroll:fullPageDown` | Space | Scroll down a full viewport |
| `scroll:top` | G, Home | Jump to the top |
| `scroll:bottom` | Shift+G, End | Jump to the bottom |

### Diff panel actions

Actions for the [diff panel](/docs/en/interactive-mode#diff-panel) that `/diff` opens in fullscreen rendering. `app:cycleDiffBase` is in the `DiffPanel` context, which is active while the panel is open; the others are `Global`.

The built-in [`cc-plugin-diff` mod](/docs/en/plugins/mods/overview#mods-built-into-claude-code) draws this panel and handles `app:cycleDiffBase`, `app:diffFileListUp`, and `app:diffFileListDown`. `app:toggleReplTab`, `app:toggleDiffNoiseFilter`, and `app:toggleDiffPreSession` reach only Claude Code's earlier panel, which `/diff` opens after you disable `cc-plugin-diff` in `/plugin`.

| Action | Default | Description |
| :- | :- | :- |
| `app:toggleReplTab` | (unbound) | Open or close the diff panel |
| `app:cycleDiffBase` | Ctrl+X B | Cycle the panel's comparison base: this session, uncommitted, then branch |
| `app:diffFileListUp` | Ctrl+Up, Meta+Up | Scroll the panel's file list up when it overflows |
| `app:diffFileListDown` | Ctrl+Down, Meta+Down | Scroll the panel's file list down when it overflows |
| `app:toggleDiffNoiseFilter` | (unbound) | Show or hide test and generated files in the panel |
| `app:toggleDiffPreSession` | (unbound) | Expand or collapse the changes from before this session |

### Model picker actions

Actions available in the `ModelPicker` context:

| Action | Default | Description |
| :- | :- | :- |
| `modelPicker:decreaseEffort` | Left | Decrease effort level |
| `modelPicker:increaseEffort` | Right | Increase effort level |
| `modelPicker:thisSessionOnly` | s | Apply highlighted model to this session only |

### Effort slider actions

Actions available in the `EffortSlider` context, the slider that opens when you run `/effort` with no arguments. The slider's Enter and Escape keys can't be rebound.

| Action | Default | Description |
| :- | :- | :- |
| `effortSlider:decreaseEffort` | Left | Move the slider to the next lower effort level. Requires v2.1.284 or later |
| `effortSlider:increaseEffort` | Right | Move the slider to the next higher effort level. Requires v2.1.284 or later |
| `effortSlider:toggleUltracode` | Tab | Turn [ultracode](/docs/en/workflows#let-claude-decide-with-ultracode) on or off for this session, when the slider [offers it](/docs/en/model-config#when-ultracode-is-available). Requires v2.1.284 or later |
| `effortSlider:thisSessionOnly` | s | Apply the focused [effort level](/docs/en/model-config#adjust-effort-level) to this session only. Requires v2.1.257 or later |

### Select actions

Actions available in the `Select` context:

| Action | Default | Description |
| :- | :- | :- |
| `select:next` | Down, J, Ctrl+N | Next option |
| `select:previous` | Up, K, Ctrl+P | Previous option |
| `select:pageUp` | PageUp | Move up one page of options |
| `select:pageDown` | PageDown | Move down one page of options |
| `select:first` | Home | First option |
| `select:last` | End | Last option |
| `select:accept` | Enter | Accept selection |
| `select:cancel` | Escape | Cancel selection |

In list panels such as `/skills`, `/mcp`, and `/tasks`, Claude Code applies your `select:pageUp`, `select:pageDown`, `select:first`, and `select:last` bindings. In most other lists, your `select:first` and `select:last` bindings apply, and the PageUp and PageDown keys page through the options.

Before v2.1.280, those other lists ignored Home, End, and your `select:first` and `select:last` bindings.

Before v2.1.283, the `/mcp` tool list paged with fixed PageUp and PageDown keys regardless of your bindings.

### Plugin actions

Actions available in the `Plugin` context:

| Action | Default | Description |
| :- | :- | :- |
| `plugin:toggle` | Space | Toggle plugin selection |
| `plugin:install` | I | Install selected plugins |
| `plugin:favorite` | F | Favorite the selected plugin so it sorts near the top of the Installed tab |

### Above-prompt actions

Actions for the band above the prompt, the shared strip where [mods](/docs/en/plugins/mods/interface#pick-where-to-draw) draw buttons, input fields, and selects. `abovePrompt:toggle` and `abovePrompt:focus` apply in the `Chat` context. The other actions apply in the [context](#contexts) of whatever has keyboard focus in the band or a pane.

| Action | Default | Description |
| :- | :- | :- |
| `abovePrompt:toggle` | Ctrl+X Ctrl+A | Collapse the band to a one-row hint, or expand it again |
| `abovePrompt:focus` | Ctrl+X Tab | Move keyboard focus into the band, then to each open [pane](#pane-actions), and from the last pane back to the prompt |
| `abovePrompt:next` | Tab | Focus the next control |
| `abovePrompt:previous` | Shift+Tab | Focus the previous control |
| `abovePrompt:press` | Enter | Press the focused button, submit the focused input field, or pick the highlighted option in a select |
| `abovePrompt:leave` | Escape | Return keyboard focus to the prompt |
| `abovePrompt:highlightNext` | Down | Highlight the next option in a focused select |
| `abovePrompt:highlightPrevious` | Up | Highlight the previous option in a focused select |

In the [`AbovePrompt` context](#contexts), Right and Left also run `abovePrompt:next` and `abovePrompt:previous` by default, and Space also runs `abovePrompt:press`.

The `AbovePrompt` context also binds Up, Down, PageUp, PageDown, Home, and End to the [pane scroll actions](#pane-actions) `pane:scrollUp` through `pane:bottom`, so to change one of those keys for the band, bind the scroll action in an `AbovePrompt` block.

### Pane actions

Actions for a pane drawn by a [mod](/docs/en/plugins/mods/interface#know-which-keys-your-mod-can-receive). The scroll, resize, and close actions apply in the `Pane` [context](#contexts). `pane:close` also applies in the `PaneField` context, so it works while one of the pane's fields has focus. `pane:next` and `pane:previous` apply in the `Global` context while more than one pane is open.

| Action | Default | Description |
| :- | :- | :- |
| `pane:scrollUp` | Up | Scroll the pane up when it has more rows than it can show |
| `pane:scrollDown` | Down | Scroll the pane down when it has more rows than it can show |
| `pane:pageUp` | PageUp | Scroll the pane up a page |
| `pane:pageDown` | PageDown | Scroll the pane down a page |
| `pane:top` | Home | Jump to the top of the pane |
| `pane:bottom` | End | Jump to the bottom of the pane |
| `pane:grow` | Ctrl+X Left, Ctrl+X Up | Give the pane more room: width when it sits beside the transcript, height when it sits above the prompt |
| `pane:shrink` | Ctrl+X Right, Ctrl+X Down | Give the pane less room: width when it sits beside the transcript, height when it sits above the prompt |
| `pane:close` | Ctrl+X X | Close the pane |
| `pane:next` | (unbound) | Show the next open pane |
| `pane:previous` | (unbound) | Show the previous open pane |

The `Pane` context also binds Tab, Shift+Tab, Enter, and Escape to the same [above-prompt actions](#above-prompt-actions) as the band, and a pane's input fields and selects use the `AbovePromptInput` and `AbovePromptSelect` contexts. [Keyboard focus and hotkeys](/docs/en/plugins/mods/interface#know-which-keys-your-mod-can-receive) lists what each key does in a pane.

### Settings actions

Actions available in the `Settings` context. The `select:accept` and `confirm:no` actions are reused from the [Select](#select-actions) and [Confirmation](#confirmation-actions) contexts with Settings-specific behavior: changes apply to each setting as soon as you change it, so Escape closes the panel with your changes saved rather than declining.

| Action | Default | Description |
| :- | :- | :- |
| `settings:search` | / | Enter search mode |
| `settings:periodDay` | D | Show the last 24 hours in the [`/usage` plan breakdown](/docs/en/costs#plan-usage-breakdown) |
| `settings:periodWeek` | W | Show the last 7 days in the `/usage` plan breakdown |
| `settings:sortByTokens` | T | Toggle sorting the `/skills` list by token count |
| `settings:retry` | R | Retry loading usage data on error |
| `settings:fixUsage` | F | Send your session the [`/usage` recommendations](/docs/en/costs#apply-recommendations-with-the-fix-shortcut) Claude Code can apply, when the `/usage` footer offers a fix. Requires v2.1.305 or later |
| `select:accept` | Enter, Space | Change the selected setting or open its submenu |
| `confirm:no` | Escape | Close the panel. Changes are already saved |

### Agents actions

Actions available in the `Agents` context, which applies in [agent view](/docs/en/agent-view), opened with `claude agents`. Requires v2.1.257 or later.

| Action | Default | Description |
| :- | :- | :- |
| `agents:switchView` | Ctrl+S | Switch [session grouping](/docs/en/agent-view#organize-the-list) between state and directory |
| `agents:togglePin` | Ctrl+T | [Pin or unpin](/docs/en/agent-view#organize-the-list) the selected session |
| `agents:find` | Ctrl+F | Find sessions by name, with the [`n:` filter](/docs/en/agent-view#filter-sessions). Requires v2.1.288 or later |
| `agents:rename` | Ctrl+R | [Rename](/docs/en/agent-view#organize-the-list) the selected session. Requires v2.1.288 or later |
| `agents:previousGroup` | Ctrl+Up, Meta+Up | Jump to the previous [group header](/docs/en/agent-view#organize-the-list). Requires v2.1.288 or later |
| `agents:nextGroup` | Ctrl+Down, Meta+Down | Jump to the next group header. Requires v2.1.288 or later |

While agent view is open, Claude Code uses the `Agents` binding for any key the `Agents` context binds, and it ignores a `Chat` or `Global` binding on the same key. For example, pressing Ctrl+S in agent view switches the session grouping rather than triggering the default `chat:stash`.

The dispatch input's external-editor shortcut isn't an `Agents` action. Agent view follows the `Chat` context's `chat:externalEditor` binding, Ctrl+G by default.

Bindings fire on single keystrokes in agent view, so the Ctrl+X Ctrl+E chord bound to `chat:externalEditor` doesn't open the editor there.

### Voice actions

Actions available in the `Chat` context when [voice dictation](/docs/en/voice-dictation) is enabled:

| Action | Default | Description |
| :- | :- | :- |
| `voice:pushToTalk` | Space | Dictate a prompt. Hold or tap depending on `/voice` mode |

### Scroll actions

Actions available in the `Scroll` context when [fullscreen rendering](/docs/en/fullscreen) is enabled:

| Action | Default | Description |
| :- | :- | :- |
| `scroll:lineUp` | `wheelup` | Scroll up one line. Mouse wheel scrolling triggers this action |
| `scroll:lineDown` | `wheeldown` | Scroll down one line. Mouse wheel scrolling triggers this action |
| `scroll:pageUp` | PageUp | Scroll up half the viewport height |
| `scroll:pageDown` | PageDown | Scroll down half the viewport height |
| `scroll:top` | Ctrl+Home | Jump to the start of the conversation |
| `scroll:bottom` | Ctrl+End | Jump to the latest message and re-enable auto-follow |
| `scroll:halfPageUp` | (unbound) | Scroll up half the viewport height. Same behavior as `scroll:pageUp`, provided for vi-style rebinds |
| `scroll:halfPageDown` | (unbound) | Scroll down half the viewport height. Same behavior as `scroll:pageDown`, provided for vi-style rebinds |
| `scroll:fullPageUp` | (unbound) | Scroll up the full viewport height |
| `scroll:fullPageDown` | (unbound) | Scroll down the full viewport height |
| `selection:copy` | Ctrl+Shift+C / Cmd+C | Copy the selected text to the clipboard |
| `selection:clear` | (unbound) | Clear the active text selection. Requires v2.1.234 or later |
| `selection:extendLeft` | Shift+Left | Extend the active selection one column left. At an empty prompt with nothing selected, show a cursor in the conversation. Arrow keys move the cursor, and Shift+arrow keys select text. The cursor requires v2.1.348 or later |
| `selection:extendRight` | Shift+Right | Extend the active selection one column right |
| `selection:extendUp` | Shift+Up | Extend the active selection one row up. Scrolls the viewport when the selection reaches the top edge |
| `selection:extendDown` | Shift+Down | Extend the active selection one row down. Scrolls the viewport when the selection reaches the bottom edge |
| `selection:extendLineStart` | Shift+Home | Extend the active selection to the start of the line |
| `selection:extendLineEnd` | Shift+End | Extend the active selection to the end of the line |
| `selection:openLink` | Ctrl+] | Open the link under the cursor that `selection:extendLeft` shows. Requires v2.1.348 or later |

## Keystroke syntax

### Modifiers

Use modifier keys with the `+` separator:

* `ctrl` or `control` - Control key
* `shift` - Shift key
* `alt`, `opt`, `option`, or `meta` - Alt key on Windows and Linux, Option key on macOS
* `cmd`, `command`, `super`, or `win` - Command key on macOS, Windows key on Windows, Super key on Linux

The `cmd` group is only detected in terminals that report the Super modifier, such as those supporting the Kitty keyboard protocol or xterm's `modifyOtherKeys` mode. Most terminals do not send it, so use `ctrl` or `meta` for bindings you want to work everywhere.

For example:

```text theme={null}
ctrl+k          Ctrl + K
shift+tab       Shift + Tab
meta+p          Option + P on macOS, Alt + P elsewhere
ctrl+shift+c    Multiple modifiers
```

### Uppercase letters

Claude Code parses key names case-insensitively, so `K` is the same binding as `k` and `ctrl+K` is the same as `ctrl+k`. To bind Shift and a letter, write `shift+k`.

### Non-US keyboard layouts

Write the key names of Ctrl shortcuts as Latin characters even when your active keyboard layout types other characters.

How Claude Code matches the key you press to a binding depends on the kind of layout:

* Under a non-Latin layout such as Cyrillic, Claude Code matches Ctrl shortcuts by the key's US-layout position when the terminal uses the Kitty keyboard protocol and reports that position. In such a terminal, with a Russian layout active, pressing Ctrl and the physical W key triggers `ctrl+w`. In a terminal that doesn't report the position, Claude Code matches whatever the terminal sends for the keypress: an ASCII control code triggers the Latin shortcut, and a keypress that arrives as the Cyrillic character matches no binding
* Under layouts that rearrange Latin letters, such as AZERTY, Claude Code matches the letter that the key types, so pressing Ctrl and the key labeled A triggers `ctrl+a`

### Chords

Chords are sequences of keystrokes separated by spaces:

```text theme={null}
ctrl+k ctrl+s   Press Ctrl+K, release, then Ctrl+S
```

Press each keystroke within 3 seconds of the one before it. If you wait longer, Claude Code cancels the chord and shows a brief notice saying so.

### Special keys

* `escape` or `esc` - Escape key
* `enter` or `return` - Enter key
* `tab` - Tab key
* `space` - Space bar
* `up`, `down`, `left`, `right` - Arrow keys
* `pageup`, `pagedown` - Page Up and Page Down keys
* `home`, `end` - Home and End keys
* `backspace`, `delete` - Delete keys
* `wheelup`, `wheeldown` - Mouse wheel scroll events

## Unbind default shortcuts

Set an action to `null` to unbind a default shortcut:

```json theme={null}
{
  "bindings": [
    {
      "context": "Chat",
      "bindings": {
        "ctrl+s": null
      }
    }
  ]
}
```

This also works for chord bindings. Unbinding every chord that shares a prefix frees that prefix for use as a single-key binding. A chord in any active context keeps its prefix reserved, so you must unbind each chord in the context that defines it.

Claude Code binds these default chords on the `ctrl+x` prefix, by context:

* `Chat`: `ctrl+x ctrl+k`, `ctrl+x ctrl+e`, `ctrl+x enter`, `ctrl+x ctrl+a`, `ctrl+x ctrl+s`, `ctrl+x tab`, `ctrl+x ctrl+=`, `ctrl+x ctrl+-`, `ctrl+x ctrl+_`, `ctrl+x =`, and `ctrl+x -`
* `Task`: `ctrl+x ctrl+b`
* `PermissionPrompt`: `ctrl+x r` in v2.1.335 or later, `ctrl+x ctrl+r` in v2.1.337 or later, and `ctrl+x y` and `ctrl+x o` in v2.1.345 or later
* `DiffPanel`: `ctrl+x b`
* `Pane`: `ctrl+x left`, `ctrl+x right`, `ctrl+x up`, `ctrl+x down`, and `ctrl+x x`
* `PaneField`: `ctrl+x x`

The `ctrl+x enter` chord requires v2.1.247 or later, `ctrl+x b`, `ctrl+x ctrl+a`, and `ctrl+x tab` require v2.1.260 or later, and `ctrl+x ctrl+s` requires v2.1.275 or later.

To reclaim `ctrl+x` itself as a single-key binding, unbind all of them:

```json theme={null}
{
  "bindings": [
    {
      "context": "Task",
      "bindings": {
        "ctrl+x ctrl+b": null
      }
    },
    {
      "context": "PermissionPrompt",
      "bindings": {
        "ctrl+x r": null,
        "ctrl+x ctrl+r": null,
        "ctrl+x y": null,
        "ctrl+x o": null
      }
    },
    {
      "context": "DiffPanel",
      "bindings": {
        "ctrl+x b": null
      }
    },
    {
      "context": "Pane",
      "bindings": {
        "ctrl+x left": null,
        "ctrl+x right": null,
        "ctrl+x up": null,
        "ctrl+x down": null,
        "ctrl+x x": null
      }
    },
    {
      "context": "PaneField",
      "bindings": {
        "ctrl+x x": null
      }
    },
    {
      "context": "Chat",
      "bindings": {
        "ctrl+x ctrl+k": null,
        "ctrl+x ctrl+e": null,
        "ctrl+x enter": null,
        "ctrl+x ctrl+a": null,
        "ctrl+x ctrl+s": null,
        "ctrl+x tab": null,
        "ctrl+x ctrl+=": null,
        "ctrl+x ctrl+-": null,
        "ctrl+x ctrl+_": null,
        "ctrl+x =": null,
        "ctrl+x -": null,
        "ctrl+x": "chat:newline"
      }
    }
  ]
}
```

If you unbind some but not all chords on a prefix, pressing the prefix still enters chord-wait mode for the remaining bindings.

## Reserved shortcuts

These shortcuts cannot be rebound:

| Shortcut | Reason |
| :- | :- |
| Ctrl+C | Hardcoded interrupt/cancel |
| Ctrl+D | Hardcoded exit |
| Ctrl+M | Claude Code always receives it as Enter |
| Ctrl+\[ | Claude Code always receives it as Escape. In terminals that use the Kitty keyboard protocol, this requires v2.1.242 or later |
| Ctrl+I | Claude Code always receives it as Tab |
| Ctrl+H | Sends the ASCII backspace byte. [How Claude Code reads it on Windows](/docs/en/terminal-config#fix-backspace-deleting-a-whole-word-on-windows) depends on your terminal and the [`CLAUDE_CODE_BS_AS_CTRL_BACKSPACE`](/docs/en/env-vars) environment variable |
| Caps Lock | Not delivered to terminal applications |

## Terminal conflicts

Some shortcuts may conflict with terminal multiplexers:

| Shortcut | Conflict |
| :- | :- |
| Ctrl+B | tmux prefix (press twice to send) |
| Ctrl+A | GNU screen prefix |
| Ctrl+Z | Unix process suspend (SIGTSTP) |

## Text fields

If you bind a bare letter, digit, or Space, you can still type that character in a text field inside a dialog or panel. One such field is the `Other` answer to a question Claude asks. While the field has focus, a printable key you press without Ctrl, Alt, or Cmd goes to the field, and Claude Code doesn't match it against your bindings.

These keys still run their bindings while the field has focus:

* Keys that don't type a character, such as Enter, Escape, Tab, and the arrow keys
* Any key pressed with Ctrl, Alt, or Cmd
* The second keystroke of a [chord](#chords) already in progress

At the main prompt, Claude Code matches every key against the active contexts, such as `Chat`, and types the key only when no binding takes it.

## Vim mode interaction

When you enable vim mode with the Editor mode setting in `/config`, keybindings and vim mode operate independently:

* **Vim mode** handles input at the text input level: cursor movement, modes, and motions
* **Keybindings** handle actions at the component level, such as toggling todos or submitting a message
* The Escape key in vim mode switches INSERT to NORMAL mode; it doesn't trigger `chat:cancel`
* Most Ctrl+key shortcuts pass through vim mode to the keybinding system
* Vim keys aren't remappable through the keybindings file. To map a two-key INSERT-mode sequence such as `jj` to Escape, use the [`vimInsertModeRemaps`](/docs/en/interactive-mode#remap-insert-mode-key-sequences) setting
* In vim NORMAL mode, `?` shows the help menu (vim behavior)
* In vim NORMAL mode, `/` opens history search, the same as Ctrl+R in standard mode

In the `Other` row of a question Claude asks, Escape doesn't cancel the question right away in vim mode. Except in [screen reader mode](/docs/en/accessibility), the row starts in INSERT mode each time you focus it. When you press Escape in the `Other` row, the row switches to NORMAL mode or drops a half-typed vim command. Press Escape again in NORMAL mode to cancel the question.

### Cancel a question with one key press

To cancel a question with one key press in vim mode, bind another key to `select:cancel` in the `Select` context. You can cancel this way from the `Other` row of a question where you select one option. In [screen reader mode](/docs/en/accessibility) or in a question where you can select several options, the bound key doesn't cancel, so cancel with Escape instead.

Pick a key that you press with Ctrl or Alt. A bare letter or digit [goes to the `Other` row](#text-fields) instead and doesn't reach your bindings. For example, to bind `Ctrl+Q`, add this to `~/.claude/keybindings.json`:

```json theme={null}
{
  "bindings": [
    {
      "context": "Select",
      "bindings": {
        "ctrl+q": "select:cancel"
      }
    }
  ]
}
```

After you save the file, press `Ctrl+Q` in the `Other` row of a question where you select one option. The question closes whether the row is in INSERT or NORMAL mode.

## Validation

Claude Code validates your keybindings and writes a warning to the debug log for:

* Invalid JSON
* Misspelled modifiers, such as `ctl+k`. Claude Code ignores the whole binding. Correct the modifier, to `ctrl+k` in this example.
* A space next to `+` in a key string, such as `ctrl+ k`. Claude Code reads the string as a [chord](#chords) of `ctrl+` followed by `k`. No keypress matches `ctrl+` on its own, so the binding never fires. Remove the space.
* Invalid context names
* Unknown action names, such as a typo of a registered action. Claude Code skips the binding and keeps any default binding for that key in effect.
* Reserved shortcut conflicts
* Duplicate bindings in the same context

Start Claude Code with [`--debug`](/docs/en/cli-reference#cli-flags) to see the details.