# Legal and compliance
Source: https://code.claude.com/docs/en/legal-and-compliance

Legal agreements, compliance certifications, and security information for Claude Code.

## Legal agreements

### License

Your use of Claude Code is subject to:

* [Commercial Terms of Service](https://www.anthropic.com/legal/commercial-terms) - for Team, Enterprise, and Claude API users
* [Consumer Terms of Service](https://www.anthropic.com/legal/consumer-terms) - for Free, Pro, Max, and Ultra users

### Commercial agreements

Whether you're using the Claude API directly (1P) or accessing it through Amazon Bedrock or Google Cloud's Agent Platform (3P), your existing commercial agreement will apply to Claude Code usage, unless we've mutually agreed otherwise.

### Can customers offer Claude Code in their products?

Unless we've mutually agreed otherwise, preinstalling or running Claude Code in your products or services (e.g. in hosted sandboxes or other agent infrastructure) requires agreeing to our [Commercial Terms of Service](https://www.anthropic.com/legal/commercial-terms) and complying with the conditions below:

* **The Claude Code binary must not be modified.** Claude Code must be installed and run as published by Anthropic, and customers may not remove, disable, or restrict any authentication method built into it (including methods that permit signing in with a Claude account or the user's own API key).
* **Customers may not pay for, resell, or intermediate Claude usage on their end users' behalf.** Each end user must authenticate with their own Anthropic API key, Claude subscription plan credentials, or 3P inference provider credential (Amazon Bedrock, Google Cloud's Agent Platform, Microsoft Foundry). That usage is billed directly to the end user under their own agreement with Anthropic or, for third-party inference providers, with the applicable provider.

**Using the Claude Code name and logo.** You can accurately say, in plain text, that your product has Claude Code preinstalled or that it runs Claude Code. But you can't use the Claude Code or Anthropic names or logos as part of your own product, feature, or company name, in your own logo, or in a way that suggests Anthropic built, endorses, or is partnered with your product. Any other use of Anthropic's names or logos is governed by our [Trademark Guidelines](https://www.anthropic.com/legal/trademark-guidelines) and requires our written permission.

Claude Code remains governed by Anthropic's standard terms (see the License and Commercial agreements sections above) regardless of the platform through which it is accessed.

## Compliance

### Healthcare compliance (BAA)

If a customer has executed a Business Associate Agreement (BAA) with Anthropic, that BAA extends to Claude Code in two configurations, depending on what is available for your organization:

* **HIPAA configuration**: local sessions in the Claude Code CLI or the Code tab in Claude Desktop, used with a Claude for Enterprise account. The organization must have HIPAA enabled and the unified HIPAA configuration applied, or the earlier configuration for Claude Code (local mode) and Cowork (local mode). See [Set up Claude Code for a HIPAA-ready organization](/docs/en/hipaa-setup).
* **Zero Data Retention**: Claude Code with [Zero Data Retention (ZDR)](/docs/en/zero-data-retention) enabled for the relevant organization. ZDR isn't available for all organizations.

The BAA covers cloud sessions and Remote Control only after the unified HIPAA configuration is applied and an Owner has the feature turned on. Under the HIPAA configuration, Claude Code in the Claude mobile app and Claude Code routed through a third-party cloud provider or a gateway aren't covered. Review the [Implementation Guide](https://trust.anthropic.com/resources?s=l1wrssd9hsbi4gak0tp5a6\&name=%5Banthropic%5D-hipaa-ready-offering-implementation-guide) for a full list of Eligible Services.

## Usage policy

### Acceptable use

Claude Code usage is subject to the [Anthropic Usage Policy](https://www.anthropic.com/legal/aup). Advertised usage limits for Pro, Max, and Ultra plans assume ordinary, individual usage of Claude Code and the Agent SDK.

### Authentication and credential use

Claude Code authenticates with Anthropic's servers using OAuth tokens or API keys. These authentication methods serve different purposes:

* **OAuth authentication** is intended exclusively for purchasers of Claude Free, Pro, Max, Ultra, Team, and Enterprise subscription plans and is designed to support ordinary use of Claude Code and other native Anthropic applications. For the sign-in steps, see [Logging in to your Claude account](https://support.claude.com/en/articles/13189465-logging-in-to-your-claude-account); for how Claude Code performs OAuth authentication, see [Authentication](/docs/en/authentication).
* **Developers** building products or services that interact with Claude's capabilities, including those using the [Agent SDK](/docs/en/agent-sdk/overview), should use API key authentication through [Claude Console](https://platform.claude.com/) or a supported cloud provider. Anthropic does not permit third-party developers to offer Claude.ai login into their own applications, or to route requests through Free, Pro, Max, or Ultra plan credentials on behalf of their users. Moreover, developers may not collect, store, or intermediate Claude.ai credentials or session tokens — sign-in to a Claude account must complete through Anthropic's own flow.

This does not restrict how customers provision and manage their own API keys or third-party inference provider credentials — for example, configuring an API key in a development environment, secrets manager, or machine image for use by the customer's own authorized users — provided the resulting usage is billed to the key owner under their agreement with Anthropic (or the applicable provider) and is not resold or intermediated as described above. Nor does it prevent an end user from signing in to the unmodified Claude Code binary with their own Claude subscription, including where a platform hosts Claude Code as described under *Can customers offer Claude Code in their products?* above.

Anthropic reserves the right to take measures to enforce these restrictions and may do so without prior notice.

For questions about permitted authentication methods for your use case, please [contact sales](https://www.anthropic.com/contact-sales?utm_source=claude_code\&utm_medium=docs\&utm_content=legal_compliance_contact_sales).

## Security and trust

### Trust and safety

You can find more information in the [Anthropic Trust Center](https://trust.anthropic.com) and [Transparency Hub](https://www.anthropic.com/transparency).

### Security vulnerability reporting

Anthropic manages our security program through HackerOne. [Use this form to report vulnerabilities](https://hackerone.com/4f1f16ba-10d3-4d09-9ecc-c721aad90f24/embedded_submissions/new).

***

© Anthropic PBC. All rights reserved. Use is subject to applicable Anthropic Terms of Service.