# Model configuration
Source: https://code.claude.com/docs/en/model-config

Configure which model Claude Code uses, effort levels, extended context, and the auto-compact window

Claude Code runs your session on the [model you set](#setting-your-model), or on the [default for your account](#default-model-setting) if you haven't set one. A session can also run on a different model, for example:

* **You're in an organization that controls models**: admins can [block models](#restrict-model-selection) or [set a default that overrides your saved model](#organization-default-model)
* **Your model is unavailable, or a safety classifier flags a request**: Claude Code can switch to a [fallback model](#fallback-models)

In your session, run `/status` to see which model you're on and `/model` to change it.

## Available models

For the `model` setting in Claude Code, you can configure either:

* A **model alias**
* A **model name**
  * Anthropic API: a full **[model name](https://platform.claude.com/docs/en/about-claude/models/overview)**
  * Amazon Bedrock: an inference profile ID or ARN
  * Microsoft Foundry: a deployment name
  * Google Cloud's Agent Platform: a version name

For guidance on which model and effort level fit different kinds of work, see [Choosing a Claude model and effort level in Claude Code](https://claude.com/blog/claude-model-and-effort-level-in-claude-code) on the blog.

> [!NOTE]
>
> The `ANTHROPIC_BASE_URL` variable changes where requests are sent. To route Claude through an LLM gateway, see [LLM gateways](/docs/en/llm-gateway).

### Model aliases

Use a model alias to select model settings without remembering exact version numbers:

| Model alias | Behavior |
| - | - |
| **`default`** | With the `--model` flag or `/model` command, reverts to the [runtime default for your account](#default-model-setting) |
| **`best`** | Uses the same model as `opus` |
| **`fable`** | Uses the [Fable model for your provider](#fable-alias-resolution) for your hardest and longest-running tasks |
| **`sonnet`** | Uses Sonnet, which suits lighter, well-scoped tasks |
| **`opus`** | Uses Opus, the recommended starting point for most coding and other complex, multi-step work |
| **`haiku`** | Uses the fast and efficient Haiku model for simple tasks |
| **`sonnet[1m]`** | Uses Sonnet with a [1 million token context window](https://platform.claude.com/docs/en/build-with-claude/context-windows#context-window-sizes-by-model) when `sonnet` resolves to Sonnet 4.6. No effect when `sonnet` already resolves to Sonnet 5 or later with its native 1M window |
| **`opus[1m]`** | Uses Opus with a [1 million token context window](https://platform.claude.com/docs/en/build-with-claude/context-windows#context-window-sizes-by-model) for long sessions. No effect when `opus` already resolves to Opus 4.7 or later with its native 1M window |
| **`opusplan`** | Special mode that uses `opus` during plan mode, then switches to `sonnet` for execution |

This table shows which model version each alias gives you on each provider:

| Provider | `opus` | `sonnet` | `haiku` |
| :- | :- | :- | :- |
| Anthropic API | Opus 5.6 | Sonnet 5.6 | Haiku 5.5 |
| [Claude Platform on AWS](/docs/en/claude-platform-on-aws) | Opus 5.6 | Sonnet 5.6 | Haiku 4.5 |
| [Claude Models on Google Cloud (Anthropic managed)](/docs/en/claude-models-on-google-cloud-anthropic-managed) | Opus 5.6 | Sonnet 5.6 | Haiku 4.5 |
| Amazon Bedrock | Opus 5.6 | Sonnet 5.6 | Haiku 4.5 |
| Google Cloud's Agent Platform, Microsoft Foundry | Opus 5.6 | Sonnet 5.6 | Haiku 4.5 |
| [Claude apps gateway](/docs/en/claude-apps-gateway) | [Set by the gateway](/docs/en/claude-apps-gateway-config#which-opus-and-sonnet-versions-developers-get) | [Set by the gateway](/docs/en/claude-apps-gateway-config#which-opus-and-sonnet-versions-developers-get) | Haiku 4.5 if the gateway offers it. Otherwise, on v2.1.354 or later, the newest Haiku that the gateway offers |

An alias can give you an earlier model version in these cases:

* **Amazon Bedrock**: you use [Mantle](/docs/en/amazon-bedrock#use-the-mantle-endpoint), or [your region keeps an older version](/docs/en/amazon-bedrock#when-a-default-model-would-run-outside-your-region)
* **Organization restrictions**: your organization [hasn't allowed the listed version](#organization-model-restrictions)
* **Fast mode**: you saved the `opus` alias and have [fast mode](/docs/en/fast-mode#opus-5-6-and-fast-mode) on

The `fable` alias gives you Fable 5.2, or Fable 5 in [Claude apps gateway](/docs/en/claude-apps-gateway) sessions.

Aliases [update over time](#version-history). To pin a model version, use its full name, such as `claude-opus-5-5`, or set the alias's environment variable, such as `ANTHROPIC_DEFAULT_OPUS_MODEL`.

> [!NOTE]
>
> Use Claude Code v2.1.354 or later with Opus 5.6 and Sonnet 5.6. Run `claude update` to upgrade. For availability under zero data retention, see [Model availability under ZDR](/docs/en/zero-data-retention#model-availability-under-zdr).

#### Sonnet 4.6 on Pro, Max, and Ultra plans

To keep using Sonnet 4.6 on a Pro, Max, or Ultra plan when you can't select it with `/model`, start a session with `claude --model claude-sonnet-4-6`. Anthropic [removed Sonnet 4.6 from the model list](https://support.claude.com/en/articles/18537562) for these plans on December 17, 2026.

If you saved Sonnet 4.6 as the model in your [user settings](/docs/en/settings#where-settings-live), Claude Code might change that setting to the `sonnet` alias.

After that change, you see a notice like this one when you next start Claude Code in the terminal:

```text theme={null}
Your default is now Sonnet 5.6, as 4.6 left the model list
```

### Work with Fable

[Claude Fable models](https://platform.claude.com/docs/en/about-claude/models/overview) are the most capable models in Claude Code, suited to tasks larger than a single sitting. To keep Fable working toward an outcome, [set a goal](/docs/en/goal). For prompting techniques, see [Prompting Claude Fable 5.2](https://platform.claude.com/docs/en/build-with-claude/prompt-engineering/prompting-claude-fable-5-2).

No Fable model is the account-type default on any plan or provider. Select one explicitly:

* **Fable 5.2**: run `/model fable`, or launch with `claude --model fable`. In [Claude apps gateway](/docs/en/claude-apps-gateway) sessions, run `/model claude-fable-5-2` instead.
* **Fable 5.1 or Fable 5**: select it by model ID. On the Anthropic API, run `/model claude-fable-5-1` or `/model claude-fable-5`, or launch with `claude --model claude-fable-5-1`. On other providers, use your provider's model ID or [pin it](#pin-models-for-third-party-deployments) with `ANTHROPIC_DEFAULT_FABLE_MODEL`.

On Pro, Max, Ultra, Team, and Enterprise plans, a `claude-fable-5-1` model saved in your user settings moves to the `fable` alias:

* **Pro, Max, or Ultra plan**: the move happens the first time you run v2.1.321 or later. In the terminal, the startup model line can show `(auto-updated)` once.
* **Team or Enterprise plan**: the move waits for your organization's settings, so it can come at a later startup, or not at all. It applies from the next session, with no `(auto-updated)` line. To check your model, run `/model`.

After the move, sessions start at Fable 5.2's default effort unless you've [set a level](#adjust-effort-level) for it. Console accounts, third-party providers, and project, local, or managed settings keep `claude-fable-5-1`.

Requests that a Fable model's safety classifiers flag, most often in cybersecurity and biology domains, trigger [automatic model fallback](#automatic-model-fallback).

> [!NOTE]
>
> Fable 5.2 requires Claude Code v2.1.321 or later, and Fable 5.1 requires v2.1.257 or later. If a request for one of them from an older version fails, see [Claude Code does not support this model](/docs/en/errors#claude-code-does-not-support-this-model). Run `claude update` to upgrade. For availability under zero data retention, see [Model availability under ZDR](/docs/en/zero-data-retention#model-availability-under-zdr).

On the Anthropic API, a Fable model appears in the `/model` picker unless [`availableModels`](#restrict-model-selection) or [organization model restrictions](#organization-model-restrictions) exclude it. When your organization can't use Fable at all, for example under [zero data retention](/docs/en/zero-data-retention#model-availability-under-zdr), the row stays in the picker grayed out, with a note on why.

#### Fable and usage credits

Depending on your plan and seat tier, Fable usage can bill to [usage credits](https://support.claude.com/en/articles/12429409-extra-usage-for-paid-claude-plans) instead of drawing on your plan's included limits. When it does, the `/model` picker shows "Requires usage credits" on the Fable row. To manage usage credits, see [Add usage credits to your subscription](/docs/en/costs#add-usage-credits-to-your-subscription).

In interactive sessions, Claude Code can show a Fable usage-credits consent prompt. You can continue on Fable using usage credits or switch to your default model. You can also dismiss the prompt:

* When you select a Fable model with `/model`, you keep your current model.
* Mid-session, Claude Code either [ends the turn](/docs/en/errors#the-prompt-to-confirm-went-unanswered) or continues it on your default model.

When you're signed in with `/login` and continue on Fable at the terminal or in VS Code, Claude Code saves that choice for later sessions. With [Remote Control](/docs/en/remote-control) connected in an interactive terminal session, you can also answer the mid-session prompt on your device, and that answer lasts for that session. Answering on your device requires Claude Code v2.1.323 or later.

The mid-session prompt waits until you answer. It can instead close at the [`dialogExpiry`](/docs/en/settings-reference#dialogexpiry) deadline, five minutes by default, in these sessions:

* A session with Remote Control connected
* A [split-pane teammate](/docs/en/agent-teams#choose-a-display-mode) session
* A [background session](/docs/en/agent-view)
* A session in an [Agent SDK](/docs/en/agent-sdk/overview) application such as VS Code

If the deadline passes, Claude Code ends the turn without sending the request and keeps your model. The prompt returns with your next message on Fable. If you send a message while the prompt is open, the turn can end the same way.

In [non-interactive mode](/docs/en/headless) with the `-p` flag, and in an Agent SDK application that doesn't show the prompt, Claude Code never asks for consent. When a Fable request there would bill to usage credits, Claude Code bills it without asking.

### Setting your model

You can configure your model in several ways, listed in order of priority:

1. **During session**: use `/model <alias|name>` to switch immediately, or run `/model` with no argument to open the picker. See [when Claude Code asks you to confirm the switch](/docs/en/prompt-caching#switching-models)
2. **At startup**: launch with `claude --model <alias|name>`
3. **Environment variable**: set `ANTHROPIC_MODEL=<alias|name>`
4. **Settings**: configure permanently in your settings file using the `model` field
5. **[Default for new sessions](#set-a-default-model-for-new-sessions)**: set `ANTHROPIC_DEFAULT_MODEL=<alias|name>`

`/model` saves your choice as the default for new sessions by writing the `model` field in your user settings. In the picker:

* `Enter`: switch model and save as your default
* `s`: switch model for this session only and leave your default unchanged. To use a different key, rebind [`modelPicker:thisSessionOnly`](/docs/en/keybindings#model-picker-actions)

Typing `/model <name>` directly behaves like `Enter`. To switch for this session only, open the picker with `/model` and press `s` on the model's row.

On an Enterprise plan, when you're logged in with your claude.ai account and save a default with `/model`, Claude Code also records the choice on that account. This requires Claude Code v2.1.280 or later.

* When your admin hasn't set an [organization default model](#organization-default-model), the [Default option](#default-model-setting) can resolve to the recorded model, and when it does, the picker's Default row shows that model's name.
* If [model restrictions](#restrict-model-selection) exclude the recorded model or it isn't available to your account, and your admin hasn't set an organization default model, the Default option resolves as if nothing were recorded.
* If you choose Default or `opusplan` in `/model`, the recorded choice doesn't change.

If you switch models with `/model`, the switch also reaches [subagents that inherit the main conversation's model](/docs/en/sub-agents#choose-a-model), because Claude Code resolves their model from the one your session is using when Claude starts them. Switch to Opus before Claude delegates research or test runs to one of them, and that work runs on Opus too. To keep a custom subagent on a smaller model, set `model` in its definition.

If you set a model with `/model` in [non-interactive mode](/docs/en/headless), with the `-p` flag, your choice applies to the current session only. `/model` in that mode requires Claude Code v2.1.205 or later.

In v2.1.144 through v2.1.152, `/model` applied to the current session only and `d` in the picker saved a default.

The `--model` flag and `ANTHROPIC_MODEL` environment variable apply only to the session you launch with them. To run different models in different terminals at the same time, launch each one with its own `--model` flag rather than switching with `/model`.

Prices in the `/model` picker appear when Claude Code talks to the Anthropic API, directly or through an [LLM gateway](/docs/en/llm-gateway) that proxies it, and the price on a row is the price of the model that row selects. On [third-party providers](/docs/en/third-party-integrations) such as Amazon Bedrock and on the [Claude apps gateway](/docs/en/claude-apps-gateway), your provider or gateway determines what you pay, so picker rows show no price. The price is a display label only; it doesn't affect which model a row selects or what your provider bills. Before v2.1.206, [Claude Platform on AWS](/docs/en/claude-platform-on-aws) and gateway sessions showed Anthropic list prices, and a row could show the price of a different model than the one it selected.

If you or your organization configure [PreModelSwitch hooks](/docs/en/hooks#premodelswitch), they run before a requested switch applies and can block it or ask you to confirm. To find out why a hook blocked a switch and what to do, see [Model switch was blocked by a PreModelSwitch hook](/docs/en/errors#model-switch-was-blocked-by-a-premodelswitch-hook).

If a [managed plugin](/docs/en/settings-reference#enabledplugins) or its hooks fail to load, you can still switch models. The plugin's PreModelSwitch hooks don't run, so a switch that one of them would have blocked can go ahead. Other PreModelSwitch hooks that loaded still run and can block it. If Claude Code before v2.1.323 refuses the switch with `so organization-managed PreModelSwitch hooks could not be checked`, update Claude Code.

To see what failed, run `/plugin` in your session and open the [**Errors** tab](/docs/en/plugins/troubleshooting#failed-to-load-hooks-from-and-hooks-that-dont-fire). If nothing is listed there, start a new session with `claude --debug` from your shell and switch to a different model, then read the [debug log](/docs/en/hooks#debug-hooks). After you fix the plugin, or a [plugin update](/docs/en/plugins/install#keep-plugins-updated) brings your admin's fix to your machine, run `/reload-plugins` in your session to get its hooks running.

When you switch models through the [Agent SDK](/docs/en/agent-sdk/overview) `setModel()` method, through an app such as the [Desktop app](/docs/en/desktop), or from a device connected through [Remote Control](/docs/en/remote-control), Claude Code checks the value at the switch:

* **Agent SDK or an app**: with Claude Code v2.1.268 or later, unless Claude Code accepts a model ID locally, as it does for your [custom model option](#add-a-custom-model-option), it confirms the ID with your provider the first time the session switches to it. The confirmation runs on every provider, and an ID your provider doesn't offer is refused at the switch instead of failing on your next request.
* **Remote Control**: on the Anthropic API, Claude Code checks the value locally and sends no request.

See [Model is not a recognized model id](/docs/en/errors#model-is-not-a-recognized-model-id) and [Model not found](/docs/en/errors#model-not-found) for the messages.

If you set the model with the `--model` flag, the `ANTHROPIC_MODEL` environment variable, or the `model` setting, Claude Code doesn't reject a mistyped value up front. The session starts, and the first request produces [There's an issue with the selected model](/docs/en/errors#theres-an-issue-with-the-selected-model). On the Anthropic API, you can see a [warning that suggests the closest name](#fix-a-mistyped-model-name) if the value nearly spells a model name or alias and doesn't start with `claude-`.

For example, start a session on Opus:

```bash theme={null}
claude --model opus
```

Then switch models from within the session:

```text theme={null}
/model sonnet
```

> [!NOTE]
>
> By default, a session you start on the Anthropic API with a Claude Opus 4 or Opus 4.1 ID such as `claude-opus-4-1` runs on the model `opus` resolves to.

Example settings file:

```json theme={null}
{
    "permissions": {
        "allow": ["Bash(npm run lint)"]
    },
    "model": "opus"
}
```

To override a model set in project or managed settings, run `/model`. The project or managed setting reapplies in new sessions.

On platforms that embed Claude Code and set [`CLAUDE_CODE_PROVIDER_MANAGED_BY_HOST`](/docs/en/env-vars), the host's model configuration takes precedence over managed model settings. A managed `availableModels` allowlist stays in force unless the host supplies its own. [Exceptions to managed settings precedence](/docs/en/settings#exceptions-to-managed-settings-precedence) says which keys and variables the host overrides.

#### Warnings for retiring models

When your Claude Code version lists a retirement date for the requested model ID on your provider, or remaps that model to a newer one, you see a warning:

* Interactive sessions show it as a startup notice.
* From v2.1.182, [non-interactive mode](/docs/en/headless) writes it to stderr in the default text output format. With `--output-format json` or `stream-json`, read the actual model from the `modelUsage` field of the [result message](/docs/en/headless#get-structured-output) instead.

For the current schedule, check the [retirement dates](https://platform.claude.com/docs/en/about-claude/model-deprecations).

#### Which model a resumed session uses

A session you resume with `claude --resume` or `--continue` keeps the model it was saved on, except in cases such as these, where it follows the [priority order](#setting-your-model) instead:

* You set an alias variable such as [`ANTHROPIC_DEFAULT_OPUS_MODEL`](#environment-variables), or [`ANTHROPIC_DEFAULT_MODEL`](#set-a-default-model-for-new-sessions) under the conditions listed in its section
* The saved model has been retired or is excluded by [`availableModels`](#restrict-model-selection)
* Your provider uses provider-specific deployment IDs rather than Anthropic model IDs, as Amazon Bedrock, Google Cloud's Agent Platform, and Microsoft Foundry do
* Your `model` setting is `haiku` and the session was saved on a Haiku or Sonnet model. For example, once `haiku` resolves to Haiku 5.5, a session saved on Haiku 4.5 resumes on Haiku 5.5.
* Your `model` setting is `opusplan` and the session was saved on an Opus or Sonnet model

To resume on a model you choose, pass `--model` or set `ANTHROPIC_MODEL`.

#### Fix a mistyped model name

Either of these warnings means Claude Code doesn't recognize the model ID you set, and the ID nearly spells a model name or alias it does recognize:

```text theme={null}
⚠ Model "<model>" isn't recognized · did you mean "<suggestion>"?
Claude Code doesn't recognize the model "<model>". Did you mean "<suggestion>"?
```

* **You mistyped the ID**: change it to the suggestion [wherever you set the model](#setting-your-model)
* **The ID is deliberate**: leave it as it is. The session sends it as you wrote it. If the context window Claude Code assumes for it is wrong, [correct the window](#correct-the-window-for-a-gateway-or-custom-model-id)

#### Set a default model for new sessions

Set `ANTHROPIC_DEFAULT_MODEL=<alias|name>` to choose the model your sessions start on by default. Requires Claude Code v2.1.236 or later.

Claude Code starts a new session on the variable's model only when none of these selects a model:

* The `--model` flag
* `ANTHROPIC_MODEL`
* A `model` value in any settings file, including the choice you save with `/model`
* An [organization default model](#organization-default-model)

A choice you save with `/model` takes precedence over the variable on later launches too. With `ANTHROPIC_MODEL` set instead, Claude Code returns to that variable's model on the next launch, whatever you saved with `/model`.

Claude Code also resolves the Default option to the variable's model, unless an organization default model applies. When the Default option resolves to the variable's model, the Default row in the `/model` picker shows the label Set by ANTHROPIC_DEFAULT_MODEL.

Claude Code ignores the variable in these cases, and the Default option resolves as if you hadn't set it:

* You set it to `default`, `inherit`, `opusplan`, or `haiku`
* [`enforceAvailableModels`](#enforce-the-allowlist-for-the-default-model) is on
* Your organization's [model restrictions](#restrict-model-selection) exclude the model
* The model isn't available to your account

> [!NOTE]
>
> If you set `ANTHROPIC_DEFAULT_MODEL` to `opus` or `sonnet` and your organization excludes version 5.6 of that model, Claude Code can use the newest allowed version instead.

When `ANTHROPIC_DEFAULT_MODEL` sets your starting model, [resumed sessions](#which-model-a-resumed-session-uses) start on that model too.

#### A new session starts on a different model than you picked

If a new session doesn't start on the model you picked with `/model`, check these causes:

* **You picked it for one session**: pressing `s` in the picker or starting with `--model` lasts one session. Press `Enter` in the picker to save a default.
* **Another setting takes priority**: check project and managed settings, `ANTHROPIC_MODEL` in your shell, and your [organization default](#organization-default-model).
* **Your choice didn't save**: see [A change you made in Claude Code is lost in new sessions](/docs/en/settings#a-change-you-made-in-claude-code-is-lost-in-new-sessions).
* **You resumed a session**: see [which model it uses](#which-model-a-resumed-session-uses).
* **A newer model replaced your pick**: to stay on one version in the terminal, save its full ID with a command such as `/model claude-opus-5-5`.

#### Claude Code switches back after you pick a model

If you see a `Switched back to` message like the following, your cloud provider or [LLM gateway](/docs/en/llm-gateway) refused Claude Code's test request for the model you picked:

```text theme={null}
Switched back to Opus 4.8 because Opus 5.5 is not available to you on Amazon Bedrock
API error: 403 ...
```

To use the model you picked, resolve the error at the end of the message, then pick it again or run `/model` with your provider's ID for it. For access and permissions, see the setup guide for [Amazon Bedrock](/docs/en/amazon-bedrock), [Google Cloud's Agent Platform](/docs/en/google-vertex-ai), or [Microsoft Foundry](/docs/en/microsoft-foundry).

## Restrict model selection

Administrators can use `availableModels` in [managed or policy settings](/docs/en/managed-settings) to restrict which models users can select. Each entry matches one of these:

* A model family such as `sonnet`
* A version prefix such as `claude-sonnet-4-5`. It also matches later model IDs that extend it with another segment. For example, `claude-fable-5` permits Fable 5, Fable 5.1, and Fable 5.2, while `claude-fable-5-1` permits Fable 5.1 only
* A full model ID such as `claude-sonnet-4-5-20250929`

To block a model the list permits, or to make each model ID entry permit only the version it names, see [Block specific models or versions](#block-specific-models-or-versions).

On platforms that embed Claude Code and set [`CLAUDE_CODE_PROVIDER_MANAGED_BY_HOST`](/docs/en/env-vars), the host's model configuration takes precedence over managed model settings, while a managed `availableModels` allowlist stays in force unless the host supplies its own; [Exceptions to managed settings precedence](/docs/en/settings#exceptions-to-managed-settings-precedence) says which keys and variables the host overrides.

When `availableModels` is set, the allowlist applies to these model selections:

* **Main session model**: `/model`, the `--model` flag, the `ANTHROPIC_MODEL` environment variable, the `model` setting, [`ANTHROPIC_DEFAULT_MODEL`](#set-a-default-model-for-new-sessions), and the model restored when [resuming a session](#setting-your-model)
* **Alias resolution**: the `ANTHROPIC_DEFAULT_OPUS_MODEL`, `ANTHROPIC_DEFAULT_SONNET_MODEL`, `ANTHROPIC_DEFAULT_HAIKU_MODEL`, and `ANTHROPIC_DEFAULT_FABLE_MODEL` environment variables cannot redirect an allowed alias to a model outside the list
* **Fast mode**: `/fast` refuses to turn on fast mode when that would switch to a model outside the list, with the message "is not in your organization's allowed models"
* **Subagent and teammate models**: the `model` field in [subagent](/docs/en/sub-agents#choose-a-model) frontmatter, the Agent tool's `model` parameter, [agent team](/docs/en/agent-teams#specify-teammates-and-models) teammate models, `CLAUDE_CODE_SUBAGENT_MODEL`, and, on v2.1.197 and earlier, the model picker in the `/agents` wizard&#x20;
* **Skill and command models**: the `model` frontmatter in [skills and commands](/docs/en/skills). To stop a skill or command from running on a [Default model](#default-model-behavior) that your list excludes, also set [`enforceAvailableModels`](#enforce-the-allowlist-for-the-default-model)
* **Advisor model**: the configured [`advisorModel`](/docs/en/advisor) setting and the `--advisor` flag
* **Background agent model**: the model selected in the [dispatch picker](/docs/en/agent-view#set-the-model-effort-and-fast-mode)

On the Anthropic API and [Claude Platform on AWS](/docs/en/claude-platform-on-aws), a model family alias, `opus`, `sonnet`, `haiku`, or `fable`, resolves to its usual model when the allowlist permits that model. When the allowlist blocks that model, Claude Code substitutes the newest version of the family that the allowlist permits and shows a notice naming both the requested and substituted models. With `["sonnet", "claude-opus-4-6"]`, for example, both `/model opus` and `--model opus` select Claude Opus 4.6, the newest permitted Opus. Before v2.1.205, an alias whose newest released version was outside the list was rejected or replaced like any other blocked selection, even when the list permitted an older version.

The substitution needs a permitted version to land on: when the allowlist permits no version of the alias's family, the alias follows the rejection and replacement behavior below like any other blocked value.

When a selection stays blocked, Claude Code handles it according to where the model was set:

* **`/model`**: Claude Code rejects the switch with an error
* **`--model` flag, `ANTHROPIC_MODEL`, or the `model` setting**: Claude Code replaces the value at startup with a warning naming both the requested and substituted models, and the session starts on the default model
* **[`ANTHROPIC_DEFAULT_MODEL`](#set-a-default-model-for-new-sessions)**: Claude Code ignores the variable
* **Subagent or teammate override**: Claude Code runs the subagent or teammate on a fallback model rather than failing the request. See [When an allowlist blocks a subagent model](/docs/en/sub-agents#when-an-allowlist-blocks-a-subagent-model) for the subagent fallback and [Specify teammates and models](/docs/en/agent-teams#specify-teammates-and-models) for the teammate fallback.

  In interactive sessions, Claude Code warns you when it substitutes a top-level subagent's model. It doesn't report a teammate's fallback.

  Where the newest-permitted-version substitution above operates, a blocked family alias follows it instead. Before v2.1.222, an alias fell back like any other blocked value on every provider
* **Skill or command override**: Claude Code ignores an override that stays blocked, and the skill or command runs on the session model. A skill or command that [runs in a subagent](/docs/en/skills#run-skills-in-a-subagent) follows the subagent behavior above instead
* **`advisorModel` setting**: the advisor is disabled for the session
* **`--advisor` flag**: Claude Code exits with an error at launch. In a [background session](/docs/en/agent-view), it starts the session without the advisor instead of exiting
* **`CLAUDE_CODE_AUTO_MODE_MODEL`**: Claude Code ignores the variable and picks the model for its [auto mode classifier requests](/docs/en/permission-modes#default-classifier-model) as if you hadn't set it

Claude Code hides excluded models from the `/model` picker. Whether a model ID you list also gets a row of its own differs by provider:

* **Anthropic API, [Claude Platform on AWS](/docs/en/claude-platform-on-aws), [Claude apps gateway](/docs/en/claude-apps-gateway), or an [LLM gateway](/docs/en/llm-gateway) set through `ANTHROPIC_BASE_URL`**: an Anthropic model ID you list that has no built-in picker row appears as its own labeled row. Claude Code adds such a row for Opus, Sonnet, and Haiku versions, such as an older version that the list pins. If you set `replaceBuiltInOptions` in a [`modelPicker`](/docs/en/settings-reference#modelpicker) lineup, that row doesn't appear. Before v2.1.199, such an ID was selectable only by typing `/model <id>`.
* **Amazon Bedrock, Google Cloud's Agent Platform, or Microsoft Foundry**: unless a model ID you list starts with `anthropic.`, Claude Code doesn't add a row for it. [Mantle model IDs](#mantle-model-ids) carry that prefix. To show a listed version that has no built-in row, also add it to a [`modelPicker`](/docs/en/settings-reference#modelpicker) lineup, which accepts IDs in your provider's format.

When Claude Code changes models on your behalf, it avoids excluded models in most of these cases:

* **[Fallback model chains](#fallback-model-chains)**: entries outside the allowlist are dropped
* **Plan-mode upgrades**: an upgrade to an excluded model [uses an allowed version or stays on the session's model](#opusplan-model-setting)
* **[Automatic model fallback](#automatic-model-fallback)**: your session switches only to an allowed model or your [Default model](#default-model-behavior)
* **[Auto mode classifier](/docs/en/permission-modes#eliminate-prompts-with-auto-mode)**: when the allowlist excludes the [default classifier model](/docs/en/permission-modes#default-classifier-model), classifier requests that would use that model run on the session model, or an Opus model in [Fable](#work-with-fable) sessions. On providers other than the Anthropic API, that Opus fallback runs on the model you set in `ANTHROPIC_DEFAULT_OPUS_MODEL` or otherwise on Opus 5, without consulting the allowlist. Requires Claude Code v2.1.210 or later
* **[Fast mode](/docs/en/fast-mode)**: enabling fast mode is refused when the model the session would run on afterward is outside the allowlist
* **Availability fallback on [Amazon Bedrock](/docs/en/amazon-bedrock#when-your-organization-enforces-a-model-allowlist), [Google Cloud's Agent Platform](/docs/en/google-vertex-ai#when-your-organization-enforces-a-model-allowlist), and Microsoft Foundry**: Claude Code can choose a replacement model outside a [prefix-matched](/docs/en/settings-reference#availablemodelsmatch) allowlist. To keep the replacement on the allowlist, also set [`enforceAvailableModels`](#enforce-the-allowlist-for-the-default-model) in managed settings.

This example puts the Sonnet and Haiku families on the allowlist:

```json theme={null}
{
  "availableModels": ["sonnet", "haiku"]
}
```

### Surface coverage

Every surface enforces the allowlist it receives. Which delivery mechanism reaches each surface differs:

| Delivery mechanism | CLI and IDE | Desktop local sessions | Web, mobile, and cloud sessions | Agent SDK and non-interactive | Cowork |
| :- | :- | :- | :- | :- | :- |
| [Server-managed settings](/docs/en/server-managed-settings) from the admin console | Enforced | Enforced | Enforced, but not delivered to [Claude Tag](https://claude.com/docs/claude-tag/overview) sessions or to sessions on a self-hosted runner that [uses Amazon Bedrock or Google Cloud's Agent Platform](/docs/en/self-hosted-environments-configuration#what-differs-from-sessions-on-the-anthropic-api) | Enforced | Not delivered. See [When the allowlist limits Cowork](#when-the-allowlist-limits-cowork). |
| [MDM or managed settings files](/docs/en/managed-settings#delivery-mechanisms) | Enforced | Enforced | Not delivered in Anthropic-hosted environments; in [self-hosted environments](/docs/en/self-hosted-environments), enforced from the runner image per [how Claude Code combines managed sources](/docs/en/managed-settings#how-claude-code-combines-managed-sources) | Enforced | Enforced where deployed |

* [Cloud sessions](/docs/en/claude-code-on-the-web), including those you start from the Desktop app, run on Anthropic-managed VMs by default: settings deployed to your device do not reach them, so deliver the allowlist through server-managed settings. Sessions your organization routes to a [self-hosted environment](/docs/en/self-hosted-environments) run on your own compute and also read the managed settings file in the runner image. [How Claude Code combines managed sources](/docs/en/managed-settings#how-claude-code-combines-managed-sources) says when that file applies. A mid-session model switch in a cloud session is rejected when the requested model is excluded by the allowlist. When the `availableModels` list in your server-managed settings is non-empty, the server rejects a request to start a cloud session at claude.ai/code or from the Desktop app on a model the list excludes.
* [Claude Tag](https://claude.com/docs/claude-tag/overview) sessions run in cloud environments but don't receive server-managed settings; in a [self-hosted environment](/docs/en/self-hosted-environments), they still read the managed settings file in the runner image. To set the model for those sessions, see [Choose the model for a scope](https://claude.com/docs/claude-tag/admins/customize#choose-the-model-for-a-scope) in the Claude Tag admin guide.
* Cowork, the agentic-work tab in the Claude Desktop app, runs its sessions on Claude Code but, by design, does not receive server-managed settings from the claude.ai admin console. claude.ai can [apply the `availableModels` list in those settings to Cowork](#when-the-allowlist-limits-cowork).
* A managed settings file applies to Cowork sessions when it is present where the session runs; remote Cowork sessions run on Anthropic-managed VMs, where a device-deployed file is not present.
* For sessions on [third-party providers](/docs/en/server-managed-settings#platform-availability) such as Amazon Bedrock, Google Cloud's Agent Platform, Microsoft Foundry, and [Claude Platform on AWS](/docs/en/claude-platform-on-aws), deliver the allowlist through MDM or managed settings files.
* Delivery from the admin console requires the session to fetch with an [eligible login](/docs/en/server-managed-settings#platform-availability) to your organization or an OAuth token issued for it. For fleets that authenticate with API keys, whether configured directly or generated by an [`apiKeyHelper`](/docs/en/settings-reference#apikeyhelper) script, deliver the allowlist through MDM or managed settings files.
* The Desktop Code tab also hosts [SSH sessions](/docs/en/desktop-ssh), which run on a remote host. They read that host's managed settings file unless a [higher-ranked source](/docs/en/managed-settings#how-claude-code-combines-managed-sources), such as server-managed settings, takes priority. See [Desktop managed settings](/docs/en/desktop#managed-settings).
* Claude Code's model pickers on claude.ai and in the Desktop app hide or grey out models excluded by your organization's allowlist. The picker state is a convenience for users; it doesn't enforce the allowlist.

#### When the allowlist limits Cowork

Your plan decides whether the `availableModels` list in your [server-managed settings](/docs/en/server-managed-settings) limits Cowork:

* **Team plans**: claude.ai applies a non-empty list to Cowork.
* **Enterprise plans**: on November 30, 2026, claude.ai stopped applying the list to Cowork sessions and to conversations in the [new unified Claude experience](https://support.claude.com/en/articles/17444462-set-up-and-manage-the-new-unified-claude-experience-for-your-enterprise-organization). Claude Code outside Cowork still follows the list.

To keep a model out of Cowork and unified conversations on an Enterprise plan, disable it in [**Organization settings > Models**](https://claude.ai/admin-settings/models). This sets an [organization model restriction](#organization-model-restrictions).

The Models page has these limits:

* It has no switch for Haiku models or for a model that isn't generally available.
* You can't disable a model there for one product alone.
* If you see a setting for the [**Auto** option](https://support.claude.com/en/articles/18415222) and turn it on, members who get Auto can still use disabled models that it covers in Chat and Cowork.

On a Team plan, members meet the `availableModels` list in Cowork's picker and in sessions that run remotely:

* **Model picker**: Cowork's picker normally hides or greys out the models outside the list, wherever the session runs
* **Remote Cowork sessions**: the server also checks the model a user picks, and rejects one outside the list
* **Unified conversations**: a conversation in the new unified Claude experience isn't checked until it runs in a remote Cowork session, for example to run code or work with files. One that moves there on a model outside the list normally switches to a listed model with no notice. There, a pick outside the list fails, normally with a message starting `Your organization's settings don't allow this model here`.
* **Sessions on the user's machine**: the list isn't enforced beyond the picker. [Where and when a policy applies](/docs/en/managed-settings#where-and-when-a-policy-applies) covers which device policy reaches those sessions.

### Default model behavior

With the default prefix matching, `availableModels` on its own can leave the Default option on the system's [runtime default](#default-model-setting) for the account until you also set [`enforceAvailableModels`](#enforce-the-allowlist-for-the-default-model). If that default is a model you intend to restrict, set `enforceAvailableModels` as well, or [block that model](#block-specific-models-or-versions).

With `availableModels: []`, named model selections are blocked and `enforceAvailableModels` has no effect.

### Enforce the allowlist for the Default model

To extend your allowlist to the [Default option](#default-model-setting), set `enforceAvailableModels: true` in managed settings alongside a non-empty `availableModels` list. For [Claude apps gateway](/docs/en/claude-apps-gateway) sessions, follow [Start sessions on a model the policy allows](/docs/en/claude-apps-gateway-config#start-sessions-on-a-model-the-policy-allows) instead.

This example enforces a list of Sonnet and Haiku models:

```json theme={null}
{
  "availableModels": ["sonnet", "haiku"],
  "enforceAvailableModels": true
}
```

If `availableModels` excludes the [default model](#default-model-setting) for a member's account type, Default switches to the first listed model that the member can use. An excluded Opus or Sonnet 5.6 default switches to version 5.5 instead, if the list permits it.

> [!WARNING]
>
> Keep at least one model in `availableModels` that every member can use. Otherwise, with the default [prefix matching](/docs/en/settings-reference#availablemodelsmatch), a member who uses Default can run a model outside the list.

Deploy `availableModels` and `enforceAvailableModels` together in the [highest-ranked managed source](/docs/en/managed-settings#how-claude-code-combines-managed-sources) you deliver.

### Control the model users run on

The `model` setting is an initial selection, not enforcement. It sets which model is active when a session starts, but users can still open `/model` and pick Default, which resolves to the system's [runtime default](#default-model-setting) regardless of what `model` is set to, unless [`enforceAvailableModels`](#enforce-the-allowlist-for-the-default-model) or the [keys that block specific versions](#block-specific-models-or-versions) apply to it.

To fully control the model experience, combine these settings:

* **`availableModels`**: restricts which named models users can switch to
* **`enforceAvailableModels`**: extends the `availableModels` allowlist to the Default option
* **`deniedModels`** and **`availableModelsMatch`**: [block specific versions](#block-specific-models-or-versions) that an `availableModels` entry would otherwise permit
* **`model`**: sets the initial model selection when a session starts
* **`ANTHROPIC_DEFAULT_SONNET_MODEL`** / **`ANTHROPIC_DEFAULT_OPUS_MODEL`** / **`ANTHROPIC_DEFAULT_HAIKU_MODEL`** / **`ANTHROPIC_DEFAULT_FABLE_MODEL`**: control what the `sonnet`, `opus`, `haiku`, and `fable` aliases resolve to, and which version the [account-type default](#default-model-setting) uses

This example starts users on Sonnet 5, limits the picker to Sonnet 5.x and Haiku, and ensures Default resolves to a model on the allowlist:

```json theme={null}
{
  "model": "claude-sonnet-5",
  "availableModels": ["claude-sonnet-5", "haiku"],
  "enforceAvailableModels": true,
  "env": {
    "ANTHROPIC_DEFAULT_SONNET_MODEL": "claude-sonnet-5"
  }
}
```

Without `enforceAvailableModels` or the `env` block, a user who selects Default in the picker gets the [runtime default](#default-model-setting) rather than the version pinned in `model`. Use `enforceAvailableModels` alone when restricting model families is enough; add the `env` block when you also need to pin which version a permitted alias such as `sonnet` resolves to.

### Merge behavior

When the [managed settings Claude Code applies](/docs/en/managed-settings#how-claude-code-combines-managed-sources) define `availableModels`, that list alone applies, unless a [host platform replaces it](/docs/en/settings#exceptions-to-managed-settings-precedence). Otherwise, lists from user, project, and local settings are [concatenated and deduplicated](/docs/en/settings#settings-precedence). Before Claude Code v2.1.175, entries from lower-precedence scopes merged into the managed list.

Within the effective list, an entry naming a specific model in a family, whether a version prefix or a full model ID, disables that family's wildcard entry. For example, with `["sonnet", "claude-sonnet-4-5"]`, users can pick only the model IDs that `claude-sonnet-4-5` [matches](#restrict-model-selection), not every Sonnet model.

### Mantle model IDs

Entries in `availableModels` that start with `anthropic.` are added to the `/model` picker as custom options. This is an exception to the alias matching described in [Pin models for third-party deployments](#pin-models-for-third-party-deployments). With the [Amazon Bedrock Mantle endpoint](/docs/en/amazon-bedrock#use-the-mantle-endpoint) enabled, Claude Code routes the entries that match the Mantle format to that endpoint. The setting still restricts the picker to listed entries, and a Mantle ID embeds a family name, so it counts as a specific entry and disables that family's wildcard: alongside any Mantle IDs, list the version prefixes or full IDs you want to keep selectable. See [Merge behavior](#merge-behavior).

### Block specific models or versions

An `availableModels` entry such as `claude-opus-5` also permits later releases that extend it, such as Opus 5.5, as soon as Claude Code supports them. Two managed settings let you hold a release back, and both require Claude Code v2.1.283 or later:

* [`deniedModels`](/docs/en/settings-reference#deniedmodels): list the models to block. A listed model is blocked even when `availableModels` permits it, and the key also works with no allowlist at all. A release that no entry blocks stays permitted
* [`availableModelsMatch`](/docs/en/settings-reference#availablemodelsmatch): set it to `"exact"` so that each model ID in `availableModels` permits only the version it names

Earlier versions ignore both keys, so also set [`requiredMinimumVersion`](/docs/en/settings-reference#requiredminimumversion) to keep those versions from starting.

This example permits Opus and Sonnet models and blocks Opus 5.5 in every spelling, including dated and provider-specific IDs:

```json theme={null}
{
  "availableModels": ["opus", "sonnet"],
  "deniedModels": ["claude-opus-5-5"]
}
```

When `deniedModels` names a model or an `"exact"` list omits it, Claude Code treats it as a [blocked selection](#restrict-model-selection):

* **In `/model`**: the model is hidden from the picker, and `/model <name>` rejects it
* **At startup**: if `--model`, `ANTHROPIC_MODEL`, or the `model` setting names a blocked model ID, Claude Code uses the Default option instead

If a [hook](/docs/en/hooks) or background request names a model that `deniedModels` blocks, such as an agent hook's `model` field, that request runs on the session's model instead.

The `deniedModels` and `availableModelsMatch` settings also apply to the Default option. If either one blocks the default model and you don't [enforce an allowlist](#enforce-the-allowlist-for-the-default-model), Claude Code steps down in this order:

1. An unblocked version of the same model family
2. A permitted model in a lower-cost family: Sonnet, then Haiku
3. The first `availableModels` entry that names a permitted model

If no step finds a model, a session on the Default option [refuses to start](/docs/en/errors#managed-settings-block-the-default-model) with an error that names the key to fix. An `"exact"` list affects the Default option only when the managed `availableModels` list names at least one model or family.

Set `deniedModels` and `availableModelsMatch` in managed settings. Claude Code ignores them anywhere else, with a warning.

### Organization model restrictions

Organization admins on Claude Enterprise plans restrict which models members can run by disabling individual models in the claude.ai admin console. This restriction is delivered with the account's entitlements when Claude Code authenticates, separate from any `availableModels` list in settings, and the server enforces the same restriction independently when a session is created. Requires Claude Code v2.1.187 or later.

The restriction applies when a member signs in or uses their own API key. Organization-scoped credentials, such as organization service keys, are not tied to a user, so the restriction does not apply to them.

The Claude Console has no model restriction control. Organizations without a Claude Enterprise plan, including those whose members authenticate through the Anthropic API, restrict models with [`availableModels`](#restrict-model-selection) in [managed settings](/docs/en/managed-settings) instead, adding [`enforceAvailableModels`](#enforce-the-allowlist-for-the-default-model) to cover the Default option. [Surface coverage](#surface-coverage) says how each surface receives and enforces these settings.

A restricted model is hidden from the `/model` picker. Selecting it by name with `--model`, the `ANTHROPIC_MODEL` environment variable, or the `model` setting shows the notice `Model "<name>" is restricted by your organization's settings. Using <model> instead.` and the session starts on an allowed model. Typing `/model <name>` for a restricted model is rejected with `Model '<name>' is restricted by your organization's settings. Run /model to choose a different model.` and the session keeps its current model.

When the organization restricts the usual model for a [model family alias](#restrict-model-selection) such as `opus`, a member who selects the alias gets one of these results:

* **Another version of the family is permitted**: Claude Code uses the newest permitted version
* **Every version is restricted**: Claude Code rejects `/model <alias>`. For an alias set with `--model`, `ANTHROPIC_MODEL`, or the `model` setting, the session starts on an allowed model.

Restrictions apply org-wide or per role:

* If you disable a model at the organization level, members lose access to it. In Chat and Cowork, the [setting for **Auto**](#when-the-allowlist-limits-cowork) can override that.
* Role-level access grants different models to different custom roles, and a member who holds several roles can use any model that one of their roles grants.
* Haiku models are always available and can't be disabled, so every member keeps at least one usable model.
* An access change takes effect on new requests within about a minute; the `/model` picker reflects it the next time a session starts.

Both restrictions apply together: a model is selectable only when it is permitted by `availableModels` and not restricted by the organization. Organization restrictions reach sessions on the Anthropic API and [LLM gateway](/docs/en/llm-gateway) deployments only. With a [gateway credential](/docs/en/llm-gateway#subscriptions-and-gateways), with [company sign-in](/docs/en/llm-gateway-rollout#set-up-sign-in-with-company-accounts), or on any other provider, use `availableModels` instead.

## Organization default model

Organization admins on Claude Enterprise plans can set a default model for Claude Code members from the claude.ai admin console, for the whole organization or per custom role. When one is set, the Default option resolves to that model. Requires Claude Code v2.1.196 or later.

The Default row in the `/model` picker shows the organization default's name with the label Org default. The label reads Org default whether the admin set the default for the whole organization or for your role. A role default covers members of that custom role and takes precedence over the organization-wide default; when several of your roles set different defaults, the most capable model applies.

The organization default is a starting point, not a restriction. These selections take precedence over it:

* the `--model` flag and the `ANTHROPIC_MODEL` environment variable
* a `model` value in [managed settings](/docs/en/managed-settings) or supplied through `--settings`
* a `model` value in your user, project, or local settings, including a model you save with `/model`

Admins can also configure the organization default to override user selection. With override on, it takes precedence over the `model` value in user, project, and local settings. A model you save with `/model` then applies for the current session, and the organization default returns in new sessions. When your selection differs, `/model` shows `Your organization's default (<model>) applies on restart`.

In the terminal, a new session still starts on the model that the `--model` flag, `ANTHROPIC_MODEL`, managed settings, or `--settings` sets, even with override on. To limit which models members can select, use [organization model restrictions](#organization-model-restrictions) or [`availableModels`](#restrict-model-selection).

Claude Code picks up an admin's change to the organization default at launch:

* **With a session open**: Claude Code reads the organization default once at startup, so a default the admin changes mid-session takes effect on the next launch.
* **With a saved model**: when the organization default doesn't override user selection, the first interactive launch after that default changes can clear the `model` key from your user settings once, so the new default applies.

The organization default passes through these restriction checks before it is adopted:

* with the default prefix matching and [`enforceAvailableModels`](#enforce-the-allowlist-for-the-default-model) set, an organization default outside the [`availableModels`](#restrict-model-selection) allowlist is remapped to a model on that list, if you can use one
* for an organization default that `deniedModels` or an `"exact"` list blocks, see [Block specific models or versions](#block-specific-models-or-versions)
* an organization default that's [restricted](#organization-model-restrictions) or unavailable for your account is skipped. The Default option can then use another role default or the organization-wide default. Otherwise, it resolves as it would [without an organization default](#default-model-setting).

As of v2.1.199, when the organization default is a different model family from your account type's usual default, the `/model` picker keeps a separate row for that usual family, so you can still switch to it for a session. In v2.1.196 through v2.1.198 that row is missing from the picker.

The organization default reaches only sessions authenticated with the Anthropic API. To set a default anywhere else, including [LLM gateway](/docs/en/llm-gateway) deployments, use the `model` key in [managed settings](/docs/en/managed-settings) instead.

## Organization effort limits

Your organization can cap the [effort level](#adjust-effort-level) in two ways. On a Claude Enterprise plan, organization admins set per-role effort limits, described below. On any plan and any provider, including Amazon Bedrock, Google Cloud's Agent Platform, and Microsoft Foundry, the [`maxEffortLevel`](/docs/en/settings-reference#maxeffortlevel) managed setting caps effort on the client instead. When both apply to a model, the lower cap applies.

Organization admins on Claude Enterprise plans can set a maximum [effort level](#adjust-effort-level) per model for each custom role, alongside role-level [organization model restrictions](#organization-model-restrictions). Requires Claude Code v2.1.195 or later.

* Levels above the cap aren't offered in the `/effort` picker, and naming a higher level with `--effort` or `/effort` runs at the cap instead. If you start a plain-text `--print` run with `--effort` above the cap, a warning on stderr names the requested and applied levels. In interactive sessions, with `json` or `stream-json` output, or in background agents, that warning goes to the [debug log](/docs/en/errors#configuration-warnings) instead.
* Caps are per model, so switching models can change which levels are available.
* When several of your roles grant the same model, the least restrictive cap applies.
* If you see `Your organization limits effort for <model>` and need the higher level, ask an organization admin to raise the limit, then restart Claude Code.
* If a request fails with `API Error: 400 Invalid effort level`, update to v2.1.314 or later and restart. If it still fails, remove any `output_config.effort` key from [`CLAUDE_CODE_EXTRA_BODY`](/docs/en/env-vars#variables).

Effort limits are delivered together with [organization model restrictions](#organization-model-restrictions) and reach the same sessions.

## How Claude Code picks a model for `default` and `opusplan`

With the `default` alias, Claude Code picks a model for your account and provider. With the `opusplan` alias, it can switch models when you enter or leave [plan mode](/docs/en/permission-modes#analyze-before-you-edit-with-plan-mode).

### `default` model setting

This table shows the default model for each account type:

| Account type | Default model |
| :- | :- |
| Pro, Max, Ultra, Team, and Anthropic API | Opus 5.6 |
| Enterprise | Opus 5.6 if [your organization allows it](#organization-model-restrictions), otherwise Opus 5.5 or another allowed model |
| Claude Platform on AWS, Claude Models on Google Cloud (Anthropic managed), and Google Cloud's Agent Platform | Opus 5.6 |
| Amazon Bedrock | Opus 5.6, or an earlier Opus on Mantle or where [your region keeps an older version](/docs/en/amazon-bedrock#when-a-default-model-would-run-outside-your-region) |
| [Claude apps gateway](/docs/en/claude-apps-gateway) | The [Opus or Sonnet version that the gateway sets](/docs/en/claude-apps-gateway-config#which-opus-and-sonnet-versions-developers-get) |
| Microsoft Foundry | Sonnet 5.6 |
| A token from [`claude setup-token`](/docs/en/authentication#generate-a-long-lived-token) on a machine with no saved login, such as a CI runner | Sonnet 5.6 |

On the Anthropic API, including subscription plans, new sessions that default to Opus 5.6 can start on Opus 5.5 if you have [fast mode](/docs/en/fast-mode#opus-5-6-and-fast-mode) on.

When an admin has set an [organization default model](#organization-default-model), `default` resolves to that model instead of the account-type default above. Requires Claude Code v2.1.196 or later. `default` can also resolve to the model you set with [`ANTHROPIC_DEFAULT_MODEL`](#set-a-default-model-for-new-sessions), under the conditions listed in its section, or to the model [recorded on your account](#setting-your-model).

When managed settings [enforce the allowlist](#enforce-the-allowlist-for-the-default-model), `default` can resolve to another model in `availableModels`. An organization default also passes through [restriction checks](#organization-default-model).

### `opusplan` model setting

The `opusplan` model alias provides an automated hybrid approach:

* **In plan mode, up to 200K tokens of conversation**: uses `opus` for complex reasoning and architecture decisions
* **In plan mode, past 200K tokens**: uses `sonnet`. To plan with `opus` again, run [`/compact`](/docs/en/commands#all-commands).
* **In execution mode**: automatically switches to `sonnet` for code generation and implementation

To request the [1M context window](#extended-context) where `opus` and `sonnet` don't have it by default, [set the model](#setting-your-model) to `opusplan[1m]`, for example with `/model opusplan[1m]`. Plan mode still uses Sonnet past 200K tokens.

On the Anthropic API and [Claude Platform on AWS](/docs/en/claude-platform-on-aws), if the [`availableModels` setting](#restrict-model-selection) blocks the version you would plan with, plan mode uses a different model:

* **`opusplan`**: the newest allowed Opus version, such as Opus 4.6 with `["sonnet", "claude-opus-4-6"]`, as long as the list also allows your default Sonnet version. If no version qualifies, plan mode uses Sonnet.
* **`haiku`, which uses Sonnet in plan mode**: the newest allowed Sonnet version, as long as the `haiku` alias itself is allowed. If no version qualifies, plan mode uses Haiku.

On Amazon Bedrock, Google Cloud's Agent Platform, Microsoft Foundry, and Mantle, plan mode stays on the session's model if you [pinned](#pin-models-for-third-party-deployments) the blocked version.

## Fallback models

Claude Code can move a request to another model when [your model is unavailable](#fallback-model-chains) or when [a safety classifier flags the request](#automatic-model-fallback).

### Fallback model chains

When the primary model is overloaded, unavailable, or returns another non-retryable server error, Claude Code can switch to a fallback model instead of failing the request. Claude Code can also switch when [a model isn't available to your account](#when-a-model-is-not-available-to-your-account).

If an [LLM gateway](/docs/en/llm-gateway) rejects a request with its own 400, 401, 402, or 403 error, Claude Code can also move to a fallback model. The following errors leave you on the current model:

* Rate-limit and transport errors
* Authentication and request-size errors from the Anthropic API
* A [denial by your organization's policy check](/docs/en/errors#automatic-retries)

Configure one or more fallback models and Claude Code tries them in order. In an interactive session, you see a notice when Claude Code switches models. Claude Code uses the fallback model for the current turn only, so your next message tries the primary model first again. Claude Code caps chains at three models after duplicate removal and ignores extra entries.

Set a chain for one session with the `--fallback-model` flag, which accepts a comma-separated list:

```bash theme={null}
claude --fallback-model sonnet,haiku
```

To persist a chain across sessions, set `fallbackModel` in [settings](/docs/en/settings) as an array:

```json theme={null}
{
  "fallbackModel": ["claude-sonnet-5", "claude-haiku-5-5"]
}
```

The `--fallback-model` flag takes precedence over the `fallbackModel` setting. Each entry accepts a model name or alias, and `"default"` expands to the default model.

Claude Code doesn't confirm the chain at startup and `/status` doesn't display it. The notice shown when a switch happens is the first visible sign that a fallback is configured.

#### Which entries Claude Code tries

When a request fails over, Claude Code tries each entry in order until one accepts it. An entry that can't be reached either, such as a retired model pinned in settings, fails over to the next one the same way. Claude Code leaves an entry out in these cases:

* **Outside the allowlist**: Claude Code drops any entry not permitted by [`availableModels`](#restrict-model-selection) when it reads the chain.
* **Smaller context window during compaction**: the chain also covers [compaction](/docs/en/context-window#what-survives-compaction), but Claude Code won't fall back to a model with a smaller context window than the primary's, since summarizing there would cut off part of the conversation first. If every fallback is smaller, compaction shows the original error and you can retry.
* **Not supported in auto mode**: in [auto mode](/docs/en/permission-modes#eliminate-prompts-with-auto-mode), and in plan mode while the classifier reviews commands, Claude Code skips models that auto mode doesn't support. Include a supported model if you use either mode.

Claude Code also applies the chain to [subagents](/docs/en/sub-agents). When a subagent's request fails over, Claude Code tries your configured fallback models in order, and the subagent continues on the model that accepts the request. Your session's model is unchanged.

#### When a model is not available to your account

If you see `Switched to <fallback> because <model> is not available`, Claude Code retried your request on another model. Claude Code can switch without a [fallback model chain](#fallback-model-chains) when the Anthropic API, [Amazon Bedrock](/docs/en/amazon-bedrock#when-a-model-is-disabled-mid-session), [Google Cloud's Agent Platform](/docs/en/google-vertex-ai#when-a-model-is-disabled-mid-session), or Microsoft Foundry refuses the model. To pick a model that your account can use, run [`/model`](#setting-your-model).

On v2.1.354 or later, Claude Code can also switch when [Claude Platform on AWS](/docs/en/claude-platform-on-aws) or [Claude Models on Google Cloud (Anthropic managed)](/docs/en/claude-models-on-google-cloud-anthropic-managed) refuses the model.

To have the request fail instead, set [`CLAUDE_CODE_DISABLE_MODEL_ACCESS_FALLBACK=1`](/docs/en/env-vars) and remove any chain you configured.

### Automatic model fallback

If a model's [safety classifiers](https://platform.claude.com/docs/en/build-with-claude/refusals-and-fallback#feature-availability) flag your request, most often for cybersecurity or biology content, Claude Code can re-run it on a fallback model. For a model that is overloaded or unavailable, see [Fallback model chains](#fallback-model-chains).

This table shows the fallback model on the Anthropic API for each [refusal category](https://platform.claude.com/docs/en/build-with-claude/refusals-and-fallback/reference/categories):

| Your model | Cybersecurity | Biology | [Cryptanalysis](#fallback-for-cryptanalysis-flags) | LLM research (`frontier_llm`) |
| :- | :- | :- | :- | :- |
| Fable 5.2 | Opus 4.8 | Opus 5 | Fable 5.1 | Opus 5 |
| Fable 5.1 or Fable 5 | Opus 4.8 | Opus 5 | Not flagged | Opus 5 |
| Opus 5.6 | Opus 4.8 | Opus 5 | Opus 5.5 | Opus 5.5 |
| Opus 5.5 | Opus 4.8 | Opus 5 | Opus 5 | Opus 5 |
| Opus 5 | Opus 4.8 | No fallback | Not flagged | No fallback |
| Sonnet 5.6 | Sonnet 5 | Sonnet 5.5 | Sonnet 5.5 | Sonnet 5 |
| Sonnet 5.5 | Sonnet 5 | No fallback | Not flagged | Sonnet 5 |

**No fallback** means the request ends with a refusal. If your account can't use the listed model, the request re-runs on another model or ends with a refusal. Cryptanalysis fallback requires Claude Code v2.1.345 or later.

On Amazon Bedrock, Google Cloud's Agent Platform, and Microsoft Foundry, Claude Code resolves these targets through your deployment's model IDs instead. See [Enable fallback on Bedrock, Agent Platform, and Foundry](#enable-fallback-on-bedrock-agent-platform-and-foundry).

When Claude Code switches a flagged request to the fallback model for its category, it re-runs the request on that model. In your main conversation, it shows a notice in the transcript. To be asked first, see [Ask before switching](#ask-before-switching). If an allowlist restricts your models, see [Restrict model selection](#restrict-model-selection) for which models your session can switch to.

After a fallback, the session continues on the fallback model. To return to your original model, run [`/model`](#setting-your-model).

#### Effort level after a fallback

When Claude Code switches your session to the fallback model, it keeps the effort level the flagged request ran at. For example, a session on Opus 5.5 at its default `medium` that falls back to Opus 4.8 stays at `medium`, although Opus 4.8 defaults to `high`.

A different level applies in cases such as these:

* **Your own change**: once you choose an effort level, pick a model in `/model`, or resume the session later, the flagged request's level no longer carries over.
* **Effort set for one turn**: if you raised the flagged turn with `ultrathink`, or a skill's `effort` frontmatter set its level, that level applies to that turn. Later turns run at the level the [effort resolution order](#adjust-effort-level) gives the fallback model.

To see the level set for your session after a fallback, run `/effort status`. To change it, run `/effort`.

#### Fallback for cryptanalysis flags

If you see the line `` Details: `[cryptanalysis]` `` in a refusal message, safeguards flagged your request in the [`cryptanalysis` refusal category](https://platform.claude.com/docs/en/build-with-claude/refusals-and-fallback/reference/categories#cryptography-research). The category covers research aimed at breaking widely used cryptography. The [Cyber Verification Program](https://support.claude.com/en/articles/14604842-real-time-cyber-safeguards-on-claude) doesn't lift flags for this research.

For the model that your request re-runs on, see the table in [Automatic model fallback](#automatic-model-fallback).

#### Check what triggered fallback

Fallback can trigger on the first request of a session, before you send anything unusual, because the first request carries workspace context such as your CLAUDE.md content and git status. A repository that contains security or biology material can trip the classifier on that context alone.

To check whether customizations are the trigger, start a session with `claude --safe-mode`, which [disables your customizations](/docs/en/debug-your-config#test-against-a-clean-configuration), such as CLAUDE.md, skills, MCP servers, and hooks. Git status and directory names are still included.

#### Ask before switching

To decide what happens each time a request is flagged, run `/config`, select **Switch models when a message is flagged**, and choose **Ask each time**. You can also set [`switchModelsOnFlag`](/docs/en/settings-reference#switchmodelsonflag) to `false` in your settings file. Claude Code then pauses at a flagged request that would switch models and gives you two options: switch to the fallback model, or edit the prompt and retry.

The first time a flagged request would switch models in an interactive session, Claude Code may ask whether to switch automatically from then on. It asks only if you haven't set `switchModelsOnFlag`, and it saves your choice as that key in your user settings.

If you choose to stay on the current model instead, the saved value is `false`, the same as **Ask each time**. If you dismiss the question, Claude Code saves nothing and asks again the next time a flagged request would switch models.

When you've chosen **Ask each time**, some cases behave differently:

* When the flagged category has no fallback model, such as a biology flag on Opus 5 or Sonnet 5.5, Claude Code doesn't show the prompt and the request ends with the refusal.
* In [cloud sessions](/docs/en/claude-code-on-the-web) on the mobile app, editing and retrying is not supported. Switch models, or continue the session from a desktop browser or the desktop app.
* In [non-interactive mode](/docs/en/cli-reference#cli-flags) and SDK integrations that can't show the prompt, a flagged request ends the turn with a refusal instead.
* In a subagent that Claude starts with the [Agent tool](/docs/en/tools-reference#agent-tool-behavior), Claude Code doesn't pause to ask. See [Subagents switch or fail without asking](#subagents-switch-or-fail-without-asking).

#### Subagents switch or fail without asking

In a built-in or custom [subagent](/docs/en/sub-agents) that Claude starts with the [Agent tool](/docs/en/tools-reference#agent-tool-behavior), Claude Code doesn't [pause to ask](#ask-before-switching) at a flagged request. If a fallback model is available, the subagent can switch to it or fail, depending on your **Switch models when a message is flagged** choice in `/config`:

* **Switch automatically**, or no choice yet: the request can re-run on the fallback model, and your session's model is unchanged
* **Ask each time**: the subagent can fail with [`Agent terminated early due to an API error`](/docs/en/errors#agent-terminated-early-due-to-an-api-error) and the refusal message

When no fallback model is available, the subagent can fail with the same error under either choice.

To let subagents switch models, choose **Switch automatically**. Your main conversation then switches without asking too.

#### Enable fallback on Bedrock, Agent Platform, and Foundry

To set up [automatic fallback](#automatic-model-fallback) on [Amazon Bedrock](/docs/en/amazon-bedrock), [Google Cloud's Agent Platform](/docs/en/google-vertex-ai), or [Microsoft Foundry](/docs/en/microsoft-foundry), set the `ANTHROPIC_DEFAULT_OPUS_MODEL` environment variable to an [Opus model ID](#pin-models-for-third-party-deployments). Set it for Fable and Sonnet sessions too. Flagged requests that fall back to Opus re-run on the version you set.

Then finish the setup for the model your session runs on:

* **Fable models**: set `ANTHROPIC_DEFAULT_FABLE_MODEL` to your Fable model ID
* **Opus 5 or later**: [start your session](#setting-your-model) with the full model ID, and use another Opus model's ID in `ANTHROPIC_DEFAULT_OPUS_MODEL`
* **Sonnet 5.5 or later**: start your session with the full model ID, and set `ANTHROPIC_DEFAULT_SONNET_MODEL` to another Sonnet model's ID for flagged requests to re-run on
* **A deployment name that Claude Code doesn't recognize, such as `team-prod`**: if it runs an Opus or Sonnet version in this list, map that version's ID to the name in [`modelOverrides`](#override-model-ids-per-version), then follow that version's step. Without a mapping, Claude Code v2.1.312 or later uses the same fallback models as for a Fable model.

The fallback model must have a context window at least as large as the session's. Fable models, Opus 5 and later, and Sonnet 5.5 and later default to the [1M context window](#extended-context) on these providers. Pin a fallback model that also defaults to 1M, such as Opus 4.8 in `ANTHROPIC_DEFAULT_OPUS_MODEL` or Sonnet 5 in `ANTHROPIC_DEFAULT_SONNET_MODEL`. Use an ID that Claude Code [can match to the model](#pin-models-for-third-party-deployments).

If a flagged request ends with a refusal, switch models with [`/model`](#setting-your-model) and retry.

#### Security research and biology workloads

Workloads in offensive security or biology, including penetration testing, Capture the Flag (CTF) exercises, and biology-adjacent codebases, trigger fallback frequently, often on the first request. If flagged requests block legitimate work, see the [Cyber Verification Program](https://support.claude.com/en/articles/14604842-cyber-verification-program) and the [Life Sciences Verification Program](https://www.anthropic.com/news/life-sciences-verification-program), or ask your Anthropic account team.

## Effort and thinking

To control how much Claude reasons before it responds, [adjust the effort level](#adjust-effort-level) or change the [extended thinking](#extended-thinking) settings.

### Adjust effort level

[Effort levels](https://platform.claude.com/docs/en/build-with-claude/effort) control adaptive reasoning, which lets the model decide whether and how much to think on each step based on task complexity.

The available effort levels depend on the model. Models not listed here do not support effort:

| Model | Levels |
| :- | :- |
| Fable models | `low`, `medium`, `high`, `xhigh`, `max` |
| Opus 4.7 and later, Sonnet 5 and later, and Haiku 5.5 | `low`, `medium`, `high`, `xhigh`, `max` |
| Opus 4.6 and Sonnet 4.6 | `low`, `medium`, `high`, `max` |

If you set a level the active model does not support, Claude Code falls back to the highest supported level at or below the one you set. For example, `xhigh` runs as `high` on Opus 4.6. Your organization or your own settings can also cap the levels a model offers; see [Organization effort limits](#organization-effort-limits).

Claude Code resolves the session's effort level in this order, taking the first that applies:

1. The [`CLAUDE_CODE_EFFORT_LEVEL`](/docs/en/env-vars#variables) environment variable

2. A level you pick in the session, such as with `/effort`, the `/model` picker, or [`applyFlagSettings()`](/docs/en/agent-sdk/typescript#applyflagsettings)

3. Launching with `--effort`

4. Your settings: the level you saved for the model or an [`effortLevel`](/docs/en/settings-reference#effortlevel) key, with the precedence between them and across settings files stated at [`modelSettings`](/docs/en/settings-reference#modelsettings)

   If an [Owner](/docs/en/server-managed-settings#access-control) turns on the [**Always start with the default model and effort level**](https://claude.ai/admin-settings/models) setting, any default level they set overrides the level in user, project, and local settings. That level applies to the [organization default model](#organization-default-model) only.

5. The model's default effort:

   * `medium`: Fable 5.2, Opus 5.5 and later, Sonnet 5.5 and later, and Haiku 5.5
   * `xhigh`: Opus 4.7
   * `high`: other models in the [effort levels table](#adjust-effort-level)

   If your organization sets a default effort level for its [organization default model](#organization-default-model), that level is the default when you run that model.

After an automatic model fallback, see [Effort level after a fallback](#effort-level-after-a-fallback) for the level that applies. For subagents and teammates, see [Effort level of subagents and teammates](#effort-level-of-subagents-and-teammates).

To set a default effort level for every model, add a top-level `effortLevel` key to project, local, or managed settings, or to the settings you pass with the `--settings` flag. In your user settings file, Claude Code ignores a top-level `effortLevel` key for Opus 5.5, Sonnet 5.5, Haiku 5.5, Fable 5.2, and newer models.

When you set low, medium, high, or xhigh with `/effort` or `/model` in an interactive session on your machine, you choose how long it lasts by how you confirm it:

* `Enter` in the `/effort` slider or the `/model` picker, or a level typed after `/effort`: save the level as your default
* `s` in the `/effort` slider or the `/model` picker: apply the level to this session only. Requires Claude Code v2.1.257 or later

Claude Code saves the level per model, under the [`modelSettings`](/docs/en/settings-reference#modelsettings) key in your user settings, so each model keeps its own saved level.

When you pick `max` in a session, it applies to that session only. To keep it across sessions, set `CLAUDE_CODE_EFFORT_LEVEL=max` in your environment.

> [!NOTE]
>
> A level you pick from the effort control on a phone or browser connected through [Remote Control](/docs/en/remote-control#what-connected-devices-see) applies to that session only.

When you set a level with `/effort` in a [`-p` run](/docs/en/headless), Claude Code applies it to that session only.

The `/effort` slider also has an **Ultracode** toggle. Ultracode is a Claude Code setting rather than a model effort level: with it on, Claude orchestrates [dynamic workflows](/docs/en/workflows) for substantive tasks, at whichever effort level the session runs at. For where it can be set persistently, see the [`ultracode`](/docs/en/settings-reference#ultracode) setting.

Turning ultracode on or off with `/effort` or the `ultracode` setting leaves the effort level unchanged. The `--effort ultracode` flag and the Agent SDK `effortLevel: "ultracode"` value turn it on and also set the level to `xhigh`. Picking a level in the `/effort` slider or the `/model` picker leaves ultracode as it was.

You can turn on ultracode through any of the following:

* **`/effort`**: run `/effort ultracode` to turn it on for the current session or `/effort ultracode off` to turn it off. In the `/effort` slider, press `Tab` to flip the **Ultracode** toggle, then `Enter` to apply it
* **`--effort` flag**: launch with `claude --effort ultracode`, which starts the session at `xhigh` effort with ultracode on
* **`ultracode` setting**: set [`"ultracode": true`](/docs/en/settings-reference#ultracode) in a settings file, with `--settings`, or in an Agent SDK control request. An [`applyFlagSettings()`](/docs/en/agent-sdk/typescript#applyflagsettings) request also accepts `effortLevel: "ultracode"`, which turns it on and sets the effort level to `xhigh`

The `/effort ultracode off` form, the slider toggle, and keeping ultracode on at effort levels other than `xhigh` require Claude Code v2.1.284 or later. Before v2.1.284, turning on ultracode set the session to `xhigh` effort, picking another level turned it off, and an effort cap below `xhigh` made it unavailable.

Passing `ultracode` to the `--effort` flag or the Agent SDK `effortLevel` value requires Claude Code v2.1.203 or later. Before v2.1.203, `--effort ultracode` printed `Unknown --effort value 'ultracode'` and the session started at the default effort.

The persisted `effortLevel` setting and the `CLAUDE_CODE_EFFORT_LEVEL` environment variable don't accept `ultracode`. If `CLAUDE_CODE_EFFORT_LEVEL` or an [effort cap](#organization-effort-limits) sets the session's level, ultracode stays on at that level.

Ultracode is unavailable when:

* [Workflows are turned off](/docs/en/workflows#turn-workflows-off)
* The model doesn't support `xhigh` effort

In those cases `--effort ultracode` starts the session with ultracode off, at the highest effort level the model and any cap allow, up to `xhigh`.

#### Choose an effort level

Each level trades token spend against capability. The default suits most coding tasks; adjust when you want a different balance.

| Level | When to use it |
| :- | :- |
| `low` | Quick exchanges where you review each result, such as brainstorming, a first sketch, or a small change like a rename |
| `medium` | Day-to-day engineering work with a clear scope, such as implementing a new feature, on Opus and Sonnet models that default to this level. Cost-sensitive work that can trade off some intelligence, on models with a higher default |
| `high` | Work where verification matters or edge cases are likely, such as fixing a bug in an existing codebase |
| `xhigh` | Deeper reasoning at higher token spend |
| `max` | Hard problems you want Claude to work through without you, such as finding security vulnerabilities. `max` may show diminishing returns and is prone to overthinking, so test before adopting it broadly |

To see the same tasks run at each level, read [Using Claude Code: Spending your effort](https://claude.dev/blog/spending-your-effort/) on the blog.

The effort scale is calibrated per model, so the same level name does not represent the same underlying value across models.

#### Use ultrathink for one-off deep reasoning

Include `ultrathink` anywhere in your prompt to request deeper reasoning on that turn without changing your session effort setting. Claude Code recognizes the keyword and adds an in-context instruction. Claude Code passes other phrases such as "think", "think hard", and "think more" through as ordinary prompt text and doesn't recognize them as keywords.

To raise that turn to `xhigh` effort as well, type the word in one of these places:

* The terminal prompt, where the word shows in rainbow colors when it can raise the turn. Requires Claude Code v2.1.311 or later.
* VS Code's chat box, where the word also shows in rainbow colors. Requires Claude Code v2.1.316 or later.
* A local session in the desktop app's Code tab. Requires Claude Code v2.1.316 or later.

If the word isn't rainbow when you start a new turn, try one of these:

* Retype it outside anything such as quotes, brackets, a path, or a command, in a prompt that doesn't start with `/`
* Unset `CLAUDE_CODE_EFFORT_LEVEL` if it's set below `xhigh`, or raise your own [`maxEffortLevel`](/docs/en/settings-reference#maxeffortlevel) to `xhigh` or above. If you're in an organization with an [effort limit](#organization-effort-limits), ask an organization admin to raise it
* Run `/model` in your session to switch to Opus 5.5 or later, Sonnet 5.5 or later, Haiku 5.5, or Fable 5.1 or later
* If `ultrathink` can't raise a turn, such as before Claude Code v2.1.347 on Amazon Bedrock, Agent Platform, or a [Claude apps gateway](/docs/en/claude-apps-gateway), [set the effort level](#set-the-effort-level) to `xhigh`

To turn the keyword off, including its in-context instruction, set `CLAUDE_CODE_DISABLE_ULTRATHINK` to `1` in your shell or in a [settings file](/docs/en/env-vars#in-settings-files). Requires Claude Code v2.1.316 or later.

#### Set the effort level

You can change effort through any of the following:

* **`/effort`**: run `/effort` with no arguments to open an interactive slider, `/effort` followed by a level name to set it directly, or `/effort auto` to clear your saved level for the active model
* **In `/model`**: use left/right arrow keys to adjust the effort slider when selecting a model. The new level starts with your next message at the latest. Until then, Claude can keep working at the old level, even on a new model. While a [source that outranks your pick](#adjust-effort-level) applies, such as `CLAUDE_CODE_EFFORT_LEVEL`, Claude works at that source's level instead.
* **`Shift+Up` and `Shift+Down`**: [move to the next higher or lower level](#change-the-effort-level-with-keyboard-shortcuts) in the prompt input, for the current session only
* **`--effort` flag**: pass a level name to set it for a single session when launching Claude Code
* **Environment variable**: set `CLAUDE_CODE_EFFORT_LEVEL` to a level name. To have Claude Code [send no effort level](#send-no-effort-level), set it to `auto` or `unset` instead
* **Settings**: set a per-model level in [`modelSettings`](/docs/en/settings-reference#modelsettings), or set [`effortLevel`](/docs/en/settings-reference#effortlevel) to `low`, `medium`, `high`, or `xhigh` as the default for models without one. `max` isn't accepted as a level in either key, and `ultracode` has its own [`ultracode`](/docs/en/settings-reference#ultracode) key
* **From a connected device**: in a [Remote Control](/docs/en/remote-control#what-connected-devices-see) session, pick a level from the effort control on your phone or in your browser. The level applies to the current session only. Requires Claude Code v2.1.234 or later
* **Skill and subagent frontmatter**: set `effort` in a [skill](/docs/en/skills#frontmatter-reference) or [subagent](/docs/en/sub-agents#supported-frontmatter-fields) markdown file to override the effort level when that skill or subagent runs

A skill's `effort` applies until the end of the turn it runs in, or for the forked subagent's run with `context: fork`. A subagent's `effort` applies while the subagent runs, unless [its invocation overrides it](/docs/en/sub-agents#choose-an-effort-level). While either one applies, the skill or subagent runs at its level, whatever level you launch with, save, or pick. If `CLAUDE_CODE_EFFORT_LEVEL` is set, that level applies instead.

A [`maxEffortLevel`](/docs/en/settings-reference#maxeffortlevel) or [organization effort cap](#organization-effort-limits) still limits the level the skill or subagent runs at. If you set `effortLevel` in [managed settings](/docs/en/managed-settings), Claude Code applies it at the settings step of the [effort resolution order](#adjust-effort-level), and users can still change the level with `/effort` or `--effort`. To keep users at or below a level, set [`maxEffortLevel`](/docs/en/settings-reference#maxeffortlevel).

#### Change the effort level with keyboard shortcuts

To move to the next higher or lower [effort level](#choose-an-effort-level), such as from medium to high, press one of these shortcuts in the prompt input. The change lasts for the current session only.

* **Raise the level**: `Shift+Up` or `Ctrl+X =`
* **Lower the level**: `Shift+Down` or `Ctrl+X -`

After `Ctrl+X`, let go of Ctrl before you press the second key, because terminals such as Apple Terminal don't send `Ctrl+=`.

If Claude Code asks **Change effort level?** after you press a shortcut and you confirm, Claude's next response can be slower and more expensive because of a [prompt cache](/docs/en/prompt-caching) miss.

> [!NOTE]
>
> The shortcuts require the following for each way you connect to Claude:
>
> * **Claude subscription or Anthropic API key**: Claude Code v2.1.311 or later in a session that [fetches feature flags](/docs/en/env-vars#features-that-need-feature-flag-fetching). The `Ctrl+X` shortcuts need v2.1.323 or later
> * **[Cloud providers](/docs/en/feature-availability#availability-by-model-provider)**: v2.1.354 or later, on Fable 5.1 or later, or on version 5.5 or later of Opus, Sonnet, or Haiku. Not available if you set [`CLAUDE_CODE_DISABLE_EXPERIMENTAL_BETAS`](/docs/en/env-vars#variables)
> * **[Claude apps gateway](/docs/en/claude-apps-gateway)**: not available

To turn off the effort shortcuts, [unbind](/docs/en/keybindings#unbind-default-shortcuts) every key listed for the [`chat:increaseEffort` and `chat:decreaseEffort`](/docs/en/keybindings#chat-actions) keybinding actions.

#### If a shortcut doesn't change the effort level

Some terminals, such as Apple Terminal, Git Bash, and Konsole, don't always pass `Shift+Up` and `Shift+Down` to Claude Code. If those keys do nothing or scroll the window, use the [Ctrl+X shortcuts](#change-the-effort-level-with-keyboard-shortcuts) instead. If the level still stays the same, check the [requirements](#change-the-effort-level-with-keyboard-shortcuts), or [pick a level with `/effort`](#adjust-effort-level).

#### Effort level of subagents and teammates

On the main conversation's model, a [subagent](/docs/en/sub-agents#choose-an-effort-level) or [teammate](/docs/en/agent-teams#specify-teammates-and-models) with [no other level set](/docs/en/sub-agents#when-a-subagent-has-no-effort-field-or-parameter) runs at the level you pick in the session or set with `--effort`. On another model, that level doesn't apply. To pick a subagent's level, set `effort` in its definition.

#### Check the effort level you set

A level in the session header, for example "with low effort", comes from your effort setting or the model's default. When you change the level, the footer also briefly shows it, though Claude might [still be working at the old level](#when-a-new-effort-level-starts).

#### When a new effort level starts

In a terminal session, once `/effort` confirms the new level, the next message you send runs at that level. You can send it after the turn in progress ends or [while Claude is still working](/docs/en/interactive-mode#queue-messages-while-claude-works):

* **After the turn ends**: you don't have to do anything until then, and it's expected if the turn finishes at the old level
* **While Claude is still working**: type a message, such as `keep going`, and press `Enter` to queue it without interrupting the turn. Claude gets it when its current tool calls finish, or when the turn ends at the latest, and works at the new level from then on.

#### Send no effort level

When Claude Code sends no effort level to a [supported model](#adjust-effort-level), the [API's default](https://platform.claude.com/docs/en/build-with-claude/effort) applies instead of Claude Code's. To have Claude Code send none, start `claude` from a shell that exports `CLAUDE_CODE_EFFORT_LEVEL` with the value `auto` or the value `unset`, which do the same thing:

```bash theme={null}
export CLAUDE_CODE_EFFORT_LEVEL=auto
```

The session header and footer show no effort level while none is sent. To confirm that none is sent, run `/effort status` at the Claude Code prompt:

* **`Effort level: auto`**: no effort level is sent.
* **`Effort level: auto (currently <level>)`**: a level is still sent. To send none, lift any cap on your effort level:
  * **[`maxEffortLevel`](/docs/en/settings-reference#maxeffortlevel) setting**: remove it or set it to `max`
  * **[Per-role limit](#organization-effort-limits)**: ask an organization admin to raise it to `high` or above, then restart Claude Code

> [!NOTE]
>
> Before v2.1.304, `/effort status` printed `Effort level: auto (currently high)` even while no level was sent.

#### Adaptive reasoning and fixed thinking budgets

Adaptive reasoning makes thinking optional on each step, so Claude can respond faster to routine prompts and reserve deeper thinking for steps that benefit from it. To ask for more or less thinking in your prompt or `CLAUDE.md` file, see [Steer thinking from the prompt](https://platform.claude.com/docs/en/build-with-claude/thinking/adaptive#steer-thinking-from-the-prompt).

Fable models, Sonnet 5 and later, Haiku 5.5, and Opus 4.7 and later always use adaptive reasoning. The fixed thinking budget mode and `CLAUDE_CODE_DISABLE_ADAPTIVE_THINKING` don't apply to them.

On Opus 4.6 and Sonnet 4.6, you can set `CLAUDE_CODE_DISABLE_ADAPTIVE_THINKING=1` to revert to the previous fixed thinking budget controlled by `MAX_THINKING_TOKENS`. See [environment variables](/docs/en/env-vars).

### Extended thinking

Extended thinking is the reasoning Claude emits before responding. On models that support [adaptive reasoning](#adjust-effort-level), the effort level is the primary control for how much thinking happens; the settings below turn thinking on or off and control how it displays. With thinking turned off on the Anthropic API, Claude Code sends effort `high` instead of a higher level to models it knows [don't accept that combination](/docs/en/errors#effort-isnt-available-with-thinking-turned-off), such as Opus 5.

| Control | How to set it |
| :- | :- |
| Toggle for the current session | Press `Option+T` on macOS or `Alt+T` on Windows and Linux |
| Set the global default | Run `/config` and toggle thinking mode. Saved as `alwaysThinkingEnabled` in `~/.claude/settings.json` |
| Disable through an environment variable | Set [`MAX_THINKING_TOKENS=0`](/docs/en/env-vars) |

Claude Code collapses thinking output by default. Press `Ctrl+O` to toggle verbose mode and see the reasoning as gray italic text. Interactive sessions on the Anthropic API receive redacted thinking blocks by default, so set [`showThinkingSummaries: true`](/docs/en/settings-reference#showthinkingsummaries) in settings if you want the full summaries available when you expand. You are charged for all thinking tokens generated, even when collapsed or redacted.

#### Where you can't turn thinking off

You can't turn thinking off on Opus 5.5 and later, Sonnet 5.5 and later, Haiku 5.5, or the Fable models. The session toggle and the `/config` row show `Thinking can't be turned off` for these models. To change how much they think, [set the effort level](#set-the-effort-level).

To stop or reduce thinking, use the step for your provider:

* **Anthropic API**: you can turn thinking off on models such as `claude-opus-5`, `claude-sonnet-5`, and `claude-haiku-4-5`. [Aliases](#model-aliases) such as `sonnet` select models where you can't, so [set the model](#setting-your-model) by its ID.
* **[Third-party providers](/docs/en/third-party-integrations)**: on providers such as Amazon Bedrock and Microsoft Foundry, models with [adaptive reasoning](#adaptive-reasoning-and-fixed-thinking-budgets) may still think with thinking off. [Lower the effort level](#set-the-effort-level) to reduce thinking.

## Extended context

For long sessions with large codebases, you can use a 1 million token context window on [models that support it](https://platform.claude.com/docs/en/models/overview#all-models).

Fable models, Sonnet 5 and later, Haiku 5.5, and Opus 4.7 and later run with the 1M window by default, with no `[1m]` suffix needed. That includes sessions on Amazon Bedrock, Google Cloud's Agent Platform, and Microsoft Foundry, and [Claude apps gateway](/docs/en/claude-apps-gateway) sessions. To run them with a 200K window instead, see [Turn off 1M context](#turn-off-1m-context).

Opus 4.6 and Sonnet 4.6 reach 1M only through their `[1m]` variant, and access to that variant depends on your plan. On Max, Ultra, Team, and Enterprise plans, including both Team Standard and Team Premium seats, Opus 4.6 with 1M context is included with your subscription. Sonnet 4.6 with 1M context requires [usage credits](https://support.claude.com/en/articles/12429409-extra-usage-for-paid-claude-plans) on every subscription plan, including Max and Ultra.

| Plan | Opus 4.6 with 1M context | Sonnet 4.6 with 1M context |
| - | - | - |
| Max, Ultra, Team, and Enterprise | Included with subscription | Requires [usage credits](https://support.claude.com/en/articles/12429409-extra-usage-for-paid-claude-plans) |
| Pro | Requires [usage credits](https://support.claude.com/en/articles/12429409-extra-usage-for-paid-claude-plans) | Requires [usage credits](https://support.claude.com/en/articles/12429409-extra-usage-for-paid-claude-plans) |
| API and pay-as-you-go | Full access | Full access |

Claude Code checks these plan requirements only when it connects to the Anthropic API directly. If you point `ANTHROPIC_BASE_URL` at an [LLM gateway](/docs/en/llm-gateway#subscriptions-and-gateways) and your saved claude.ai login stays the active credential, Claude Code doesn't check your plan's usage credits. The `[1m]` options stay available in `/model`, and the gateway decides whether the request succeeds. Before v2.1.229, Claude Code rejected `/model sonnet[1m]` in that configuration when it couldn't confirm usage credits on the account.

For plans where extended context is included with your subscription, usage remains covered by your subscription. For plans that access extended context through usage credits, tokens are billed to usage credits. See [Long context pricing](https://platform.claude.com/docs/en/about-claude/pricing#long-context-pricing) for what long prompts cost on the Anthropic API.

### Select 1M context for Opus 4.6 or Sonnet 4.6

For Sonnet 4.6 on [Pro, Max, and Ultra plans](#sonnet-4-6-model-list), start a session with `claude --model 'claude-sonnet-4-6[1m]'`.

To select a 1M variant by name, append the `[1m]` suffix to a model alias or a full model name:

```text theme={null}
# Append [1m] to a full model name
/model claude-opus-4-6[1m]
/model claude-sonnet-4-6[1m]

# Or to an alias: the suffix applies to the model the alias resolves to
/model opus[1m]
```

### Context window behind an LLM gateway

If you set `ANTHROPIC_BASE_URL` to an [LLM gateway](/docs/en/llm-gateway) or another proxy, Claude Code gives each model it recognizes the same context window the model has on the Anthropic API. [Models that run with the 1M window by default](#extended-context) get it with no `[1m]` variant. A model that reaches 1M only through its `[1m]` variant, such as Opus 4.6, runs at 200K without it.

Claude Code can't detect a lower limit that the gateway or the server behind it enforces. If your gateway rejects requests above 200K tokens, set [`CLAUDE_CODE_AUTO_COMPACT_WINDOW=200000`](/docs/en/env-vars) in the environment that starts Claude Code, so sessions on every model [compact at that boundary](#set-the-auto-compact-window).

### Turn off 1M context

To keep sessions at a 200K window, set `CLAUDE_CODE_DISABLE_1M_CONTEXT=1` in your shell or in a [settings file](/docs/en/env-vars#set-environment-variables). Claude Code removes the `[1m]` model variants from the model picker. It also treats [models that run with the 1M window by default](#extended-context) as having a 200K context window:

* With auto-compaction on, sessions compact at the 200K boundary through [auto-compaction](#set-the-auto-compact-window). Setting the auto-compact window above 200K doesn't lift the hold, because Claude Code caps that window at the model's context window.
* With auto-compaction off, sessions stop at the 200K boundary with the [context-limit error](/docs/en/errors#prompt-is-too-long) instead of compacting.

### Haiku 5.5 context window and pricing

On the Anthropic API, Haiku 5.5 runs with the 1M context window on every plan.

A Haiku 5.5 request costs more per token when its prompt is longer than 100K tokens. See [Anthropic pricing](https://platform.claude.com/docs/en/about-claude/pricing) for both rates. By default, a Haiku 5.5 session compacts [near 400K tokens](#compaction-near-400k-on-a-1m-model), or [later in some cases](#sessions-that-run-past-400k-on-auto). To compact earlier, [set a smaller auto-compact window](#set-the-auto-compact-window) for the model.

## Context window and auto-compaction

The auto-compact window is how full the context window can get before Claude Code compacts the conversation. For what compaction keeps and drops per mechanism, see [What survives compaction](/docs/en/context-window#what-survives-compaction).

### Set the auto-compact window

> [!NOTE]
>
> If Claude Code warned about the value of `CLAUDE_CODE_AUTO_COMPACT_WINDOW`, see [the variable's values and warnings](#claude_code_auto_compact_window-values).

You can set the auto-compact window in these places:

* **For the current model, in this session and later ones**: run `/autocompact` with a value, like `/autocompact 500k`. Claude Code saves it to your user settings under the current model in [`modelSettings`](/docs/en/settings-reference#modelsettings) and applies it to the current session. If a higher-priority [settings scope](/docs/en/settings#settings-precedence) such as managed settings sets its own window for that model or for every model, the command saves your value but the session keeps that scope's window, and the command says so. Run `/autocompact auto` to return to the window tuned for your model. Before v2.1.288, the command saved one window for every model, as the top-level `autoCompactWindow`.
* **For every model**: set [`autoCompactWindow`](/docs/en/settings-reference#autocompactwindow) in a settings file, such as `"autoCompactWindow": 200000` in `~/.claude/settings.json`. A window you saved for a model with `/autocompact` takes precedence over this key in the same file for that model.
* **For one launch**: start Claude Code with the [`--autocompact`](/docs/en/cli-reference#cli-flags) flag, such as `claude --autocompact 500k`. A size you pass with the flag overrides a window set in any settings scope, including managed settings, without changing your saved setting.
* **In scripts and cloud environments**: set [`CLAUDE_CODE_AUTO_COMPACT_WINDOW`](/docs/en/env-vars) to a token count such as `200000`. Unless Claude Code [ignores the value](#claude_code_auto_compact_window-values), the variable takes precedence over the command, the flag, and the `autoCompactWindow` setting. `/autocompact` then reports the override without saving.
* **For one subagent**: see [Set the auto-compact window for one subagent](/docs/en/sub-agents#subagent-auto-compact-window).

The command and the flag accept a window size of 100K tokens or more, in any of these forms:

* A plain token count, such as `200000`
* A `k` or `M` suffix, such as `500k` or `1M`
* A bare number from 100 to 1000, meaning thousands, so `200` sets 200,000

Whichever way you set the window, Claude Code caps it at the model's context window.

#### Save an auto-compact window for cloud sessions

To set the auto-compact window for your [cloud sessions](/docs/en/claude-code-on-the-web), run [`/autocompact`](#set-the-auto-compact-window) with a size during a terminal, VS Code, [Desktop app](/docs/en/desktop), or claude.ai/code session. If you're signed in with a claude.ai subscription, Claude Code saves the size to your account for the current model.

Run the command outside a [project thread](/docs/en/claude-projects), in a session where the `CLAUDE_CODE_AUTO_COMPACT_WINDOW` environment variable is unset. In the terminal or VS Code, use Claude Code v2.1.340 or later with [feature-flag fetching](/docs/en/env-vars#features-that-need-feature-flag-fetching) on. To clear the current model's saved size, run `/autocompact auto`.

Whether a cloud session uses the size saved to your account depends on the session type:

* **Most cloud sessions you start, such as from claude.ai/code**: these sessions use the size saved to your account unless it's overridden, such as in the repository's `.claude/settings.json` or with the [cloud environment's](/docs/en/cloud-environments#set-environment-variables) `CLAUDE_CODE_AUTO_COMPACT_WINDOW` variable
* **[Project threads](/docs/en/claude-projects), [cloud scheduled tasks](/docs/en/routines), and [self-hosted sessions](/docs/en/self-hosted-environments)**: these sessions don't use the size saved to your account

#### Values and warnings for `CLAUDE_CODE_AUTO_COMPACT_WINDOW`

A warning that quotes your `CLAUDE_CODE_AUTO_COMPACT_WINDOW` value means your session isn't using the value as you set it. To stop the warning, set a number such as `CLAUDE_CODE_AUTO_COMPACT_WINDOW=200000`. On Claude Code v2.1.304 or later, you can also write the number with `k` for thousands or `M` for millions, as in `200k` or `1M`.

Find your warning's wording in the first column, then read across for the window your session uses and what to change:

| Your warning contains | Window the session uses | What to change |
| :- | :- | :- |
| `reads as <N> tokens, so Claude Code treats it as the 100k minimum` | The smaller of 100,000 tokens and your model's context window | Set at least `100000`, such as `200000`, or `200k` if you meant `200` as thousands |
| `isn't a usable size, so Claude Code ignores it` | The window from `--autocompact`, `/autocompact`, or `autoCompactWindow`, or the [default](#default-auto-compact-thresholds) when none is set | Set a number such as `200000`, or unset the variable |

A number with no suffix is read as that many tokens, so `CLAUDE_CODE_AUTO_COMPACT_WINDOW=200` means 200 tokens even though `/autocompact 200` means 200,000.

### Default auto-compact thresholds

If you don't set an auto-compact window, Claude Code compacts when the conversation reaches the model's context limit, except in these sessions:

* Sonnet 4.6 and Opus 4.6 without [extended context](#extended-context) compact at the 200K boundary
* When you set [`CLAUDE_CODE_DISABLE_1M_CONTEXT=1`](/docs/en/env-vars), models with a native 1M window, such as Sonnet 5 and the Fable models, compact at the 200K boundary
* Current models with a native 1M window compact [near 400K tokens](#compaction-near-400k-on-a-1m-model) by default or [later in some cases](#sessions-that-run-past-400k-on-auto). These models include the Fable models, Sonnet 5 and later, Haiku 5.5, and Opus 4.7 and later. Behind a custom `ANTHROPIC_BASE_URL`, see [the context window behind a gateway](#context-window-behind-a-gateway)
* Sessions on a model ID Claude Code doesn't recognize, such as an [LLM gateway](/docs/en/llm-gateway) alias, compact at the context window Claude Code assumes for the ID; see [Correct the window for a gateway or custom model ID](#correct-the-window-for-a-gateway-or-custom-model-id)
* [Cloud sessions](/docs/en/claude-code-on-the-web#manage-context) can compact before these thresholds

See the [`idleCompaction`](/docs/en/settings-reference#idlecompaction) setting for when Claude Code also compacts a conversation you leave idle.

#### Compaction near 400K on a 1M model

By default, your session uses `auto`, an auto-compact window that Anthropic tunes per model for the best cost and performance. On [current models with a native 1M context window](#default-auto-compact-thresholds), `auto` is 400K, so your session compacts near 400K tokens, or [later in some cases](#sessions-that-run-past-400k-on-auto). Your later requests are smaller when compaction runs sooner, so long sessions use fewer tokens.

A notice like this one means your session is on `auto` at 400K:

```text theme={null}
This session is on auto, which now autocompacts near 400k tokens instead of 1m to lower the cost of long sessions. To opt out, run /autocompact 1m.
```

On `auto` at 400K, compaction runs at about 367K tokens.

`auto` is the recommended setting, so you can keep working as you are. To use the full 1M, set the window yourself:

* **Use the full 1M on the current model**: run `/autocompact 1M` in your session. On your own machine, the size is saved for later sessions on that model version, and compaction runs at about 967K tokens.

* **Keep 1M for your organization**: in [managed settings](/docs/en/managed-settings), add a [`modelSettings`](/docs/en/settings-reference#modelsettings) entry for each 1M model version, such as `"claude-opus-5-5": { "autoCompactWindow": 1000000 }`. The managed entry replaces the size a developer saved for that model. A developer can still override it with `--autocompact` or `CLAUDE_CODE_AUTO_COMPACT_WINDOW`.

  If a computer that runs the Desktop app has no managed settings yet, also set [`parentSettingsBehavior`](/docs/en/settings-reference#parentsettingsbehavior) to `"merge"` so [Desktop's own policy](/docs/en/managed-settings#let-an-embedding-host-add-policy) still applies. If Desktop users on Windows work in WSL, also [allow WSL sessions](/docs/en/admin-setup#wsl-sessions-in-claude-code-desktop), which Desktop turns off on managed devices.

* **Use the full 1M in cloud sessions**: run `/autocompact 1M` in a [cloud session](/docs/en/claude-code-on-the-web#manage-context). See [when the command also saves the size for later cloud sessions](#save-a-window-for-cloud-sessions). For later sessions on one repository, commit the same `modelSettings` entry to its `.claude/settings.json`. You can also add `CLAUDE_CODE_AUTO_COMPACT_WINDOW=1000000` to your cloud environment's [variables](/docs/en/cloud-environments#set-environment-variables), which applies to every model. A [project's threads](/docs/en/claude-projects#choose-models-and-let-claude-manage-context) keep their own window.

* **Set a size for every model or in scripts**: see [Set the auto-compact window](#set-the-auto-compact-window).

A conversation you leave idle can still compact below the size you set. To prevent that, turn off [idle compaction](/docs/en/settings-reference#idlecompaction).

To check your session's auto-compact window, run `/autocompact` with no value. In a resumed conversation, wait for a reply from Claude first. Check again after you switch to a newer model, because Anthropic continues to evaluate `auto` for future models and can set a different window.

#### Answer the one-time 400K prompt

If you see a prompt titled **Autocompact now defaults to 400k tokens**, choose which of your native 1M models use [`auto` at 400K](#compaction-near-400k-on-a-1m-model):

| If you choose | What happens to those models |
| :- | :- |
| **Apply (all models)** | They move to `auto`, and you lose the sizes you saved for them |
| **Apply** for the current model only | That model moves to `auto`. The others keep their saved size, or get 1M saved if they were on `auto`. |
| **Keep** | Your saved sizes stay, and models in your `/model` picker that were on `auto` get 1M saved. When you switch to a model version released later, you have no saved size for it. |

If you close the prompt, no setting changes, so models on `auto` compact near 400K. To change your answer later, run `/autocompact 1M` or `/autocompact auto` for the model you're using.

If you're signed in with a claude.ai subscription, your **Apply** or **Keep** answer can carry over to your cloud sessions. If a new cloud session doesn't follow your answer, [save or clear the auto-compact window for cloud sessions](#save-a-window-for-cloud-sessions).

#### Sessions that run past 400K by default

In cases such as these, your session's auto-compact window on a current native 1M model is larger than 400K, so the session can run past 400K tokens before it compacts:

| Case | Auto-compact window your session uses |
| :- | :- |
| You send more than about 180K tokens of system prompt, tools, and instruction files with each request | Raised for that conversation |
| You start the session by resuming a conversation that's already past 400K tokens, such as with `claude --resume` | 1M until the conversation compacts |
| You run a [Desktop scheduled task](/docs/en/desktop-scheduled-tasks), a [cloud scheduled task](/docs/en/routines), or a session in a [self-hosted environment](/docs/en/self-hosted-environments) | 1M |
| You run a Claude Code version before v2.1.334. For a local Desktop session, check the [Code tab's Claude Code version](/docs/en/desktop#claude-code-version-in-the-code-tab), which can differ from your terminal's. | 1M |

To compact sooner, update Claude Code if you run an older version, or [set a smaller window](#set-the-auto-compact-window).

If you see the notice `Raised this conversation's auto-compact window`, use fewer tools or shorter instruction files instead, because a smaller window can refill right after each compaction. In a terminal session, run `/autocompact` to see the raised size.

### Correct the window for a gateway or custom model ID

Either of these warnings means Claude Code doesn't recognize your session's model ID and assumes the context window the warning names:

```text theme={null}
⚠ Model "my-gateway-opus" isn't recognized · context assumed to be 1m tokens · ...
Claude Code doesn't recognize the model "my-gateway-opus", so it assumes a context window of 1m tokens. Update Claude Code, or see https://code.claude.com/docs/en/model-config#correct-the-window-for-a-gateway-or-custom-model-id to set the window.
```

Claude Code [auto-compacts](#default-auto-compact-thresholds) the conversation to fit the assumed window, so if the warning names the model's real context window, there is nothing to correct. Otherwise, give Claude Code the real window:

* **A model newer than your Claude Code version**: run `claude update` in your shell. If Claude Code recognizes the ID after the update, you don't need to configure anything else.
* **Your gateway's or provider's name for a model Claude Code knows**: add a [`modelOverrides`](#override-model-ids-per-version) entry that maps the Anthropic model ID to your ID, such as `"claude-opus-4-8": "my-gateway-opus"`. You can instead list your ID in a [`modelPicker`](/docs/en/settings-reference#fields-for-modelpicker) row with `behavesAs` set to that model.
* **A model with a 1M window**: append `[1m]` to the ID where you set the model, such as `claude --model 'my-gateway-opus[1m]'` in your shell. If you [turned off 1M context](#turn-off-1m-context), you get the same window with or without the suffix.
* **Any other window**: set [`CLAUDE_CODE_MAX_CONTEXT_TOKENS`](/docs/en/env-vars) to the window size in tokens in the environment that starts Claude Code, such as `CLAUDE_CODE_MAX_CONTEXT_TOKENS=400000`. For an unrecognized ID that doesn't start with `claude-` and has no `[1m]` suffix, the variable takes effect on its own. For any other ID, check [which IDs it applies to](#which-ids-claude_code_max_context_tokens-applies-to) first.

Once Claude Code recognizes the ID or uses the window you gave it, the warning no longer appears when you start a session on that ID.

#### Which IDs `CLAUDE_CODE_MAX_CONTEXT_TOKENS` applies to

On an [LLM gateway](/docs/en/llm-gateway) or other custom deployment, Claude Code can assume a context window for the model ID that differs from the model's real window, whether or not it resolves the ID to a Claude model. Set [`CLAUDE_CODE_MAX_CONTEXT_TOKENS`](/docs/en/env-vars) to the window Claude Code should assume instead.

The variable works differently for an unrecognized ID, an unrecognized ID with `[1m]`, and an ID that Claude Code recognizes:

* If Claude Code doesn't recognize the ID and the ID doesn't contain `[1m]`, the variable applies on its own and proactive compaction continues at the declared window. For an ID such as `claude-sonnet-latest`, this requires Claude Code v2.1.324 or later.
* If Claude Code doesn't recognize the ID and the ID contains `[1m]`, in any casing, Claude Code assumes a 1M window for it. A value under 1M in the variable doesn't apply on its own. To correct the window while keeping proactive compaction, also set [`CLAUDE_CODE_DISABLE_1M_CONTEXT=1`](/docs/en/env-vars). With that variable set, Claude Code sizes the ID like the same ID without `[1m]`, so `CLAUDE_CODE_MAX_CONTEXT_TOKENS` applies.

  With a declared window above 200K, the warning that [the 200K limit isn't enforced](/docs/en/errors#the-200k-limit-isnt-enforced) is expected in this configuration.
* If the ID resolves to a model Claude Code recognizes, the variable takes effect only when you also set [`DISABLE_COMPACT`](/docs/en/env-vars), which disables all compaction.

  For example, an ID that contains a Claude model name that Claude Code knows, such as `anthropic/claude-opus-4-8`, `us.anthropic.claude-…-v1:0`, or the dated `claude-sonnet-4-5@20250929`, resolves to that model. This includes IDs that also contain `[1m]`: Claude Code resolves `claude-opus-4-8[1m]` to Opus 4.8 even with `CLAUDE_CODE_DISABLE_1M_CONTEXT` set.

For a model ID Claude Code doesn't recognize, set [`CLAUDE_CODE_DISABLE_UNKNOWN_MODEL_WINDOW_ENFORCEMENT=1`](/docs/en/env-vars) to have Claude Code compact only after the API rejects the conversation with a [too-long error Claude Code recognizes](/docs/en/errors#prompt-is-too-long). Claude Code doesn't run that recovery when a gateway [rewrites the error](/docs/en/llm-gateway-connect#troubleshoot-gateway-errors) to wording Claude Code doesn't recognize.

## Checking your current model

You can see which model you're currently using in two places:

* In the [status line](/docs/en/statusline), if you have one configured
* In `/status`, which also displays your account information

## Add a custom model option

Use `ANTHROPIC_CUSTOM_MODEL_OPTION` to add a single custom entry to the `/model` picker without replacing the built-in aliases. This is useful for testing model IDs that Claude Code does not list by default. For LLM gateway deployments, Claude Code can populate the picker from the gateway's `/v1/models` endpoint when `CLAUDE_CODE_ENABLE_GATEWAY_MODEL_DISCOVERY=1` is set, so this variable is needed only when discovery is disabled or does not return the model you want. See [gateway model discovery](/docs/en/llm-gateway-protocol#model-discovery).

To list several models instead, in your own order and under labels you choose, set [`modelPicker`](/docs/en/settings-reference#modelpicker). Its entry says which rows the picker keeps when that lineup replaces the built-in one.

This example sets all three variables to make a gateway-routed Opus deployment selectable. Claude Code reads environment variables at startup, so run the exports before launching `claude`, or restart an existing session to pick them up:

```bash theme={null}
export ANTHROPIC_CUSTOM_MODEL_OPTION="my-gateway/claude-opus-5-5"
export ANTHROPIC_CUSTOM_MODEL_OPTION_NAME="Opus via Gateway"
export ANTHROPIC_CUSTOM_MODEL_OPTION_DESCRIPTION="Custom deployment routed through the internal LLM gateway"
```

`ANTHROPIC_CUSTOM_MODEL_OPTION_NAME` and `ANTHROPIC_CUSTOM_MODEL_OPTION_DESCRIPTION` are optional:

* If you omit the name, the entry shows the model's name when Claude Code [recognizes the ID](#customize-pinned-model-display-and-capabilities), and the model ID otherwise.
* If you omit the description, Claude Code uses `Custom model (<model-id>)`.

Claude Code lists the custom entry after the built-in entries, and any [`modelPicker`](/docs/en/settings-reference#modelpicker) rows you append come after it.

When [`availableModels`](#restrict-model-selection) is set, include the custom model ID in the allowlist as well. Otherwise Claude Code filters the custom entry from the picker and rejects a `--model` selection of it like any other excluded model.

A custom ID that embeds a family name, such as `my-gateway/claude-opus-5-5`, counts as a specific entry for that family and disables its wildcard, so also list the versions you intend to keep selectable. See [Merge behavior](#merge-behavior).

## Environment variables

Use the following environment variables to control the model names that the aliases map to. Each value must be a full model name, or the equivalent identifier for your API provider. To choose the model your sessions start on, set [`ANTHROPIC_DEFAULT_MODEL`](#set-a-default-model-for-new-sessions), which this table omits.

| Environment variable | Description |
| - | - |
| `ANTHROPIC_DEFAULT_FABLE_MODEL` | The model to use for `fable`, and the model ID Claude Code recognizes as a Fable model for [automatic model fallback](#automatic-model-fallback) on third-party providers |
| `ANTHROPIC_DEFAULT_OPUS_MODEL` | The model to use for `opus`, or for `opusplan` when Plan Mode is active. |
| `ANTHROPIC_DEFAULT_SONNET_MODEL` | The model to use for `sonnet`, or for `opusplan` when Plan Mode is not active. |
| `ANTHROPIC_DEFAULT_HAIKU_MODEL` | The model to use for `haiku`, or background functionality |
| `CLAUDE_CODE_SUBAGENT_MODEL` | The default model for [subagents](/docs/en/sub-agents#choose-a-model), [agent team](/docs/en/agent-teams#specify-teammates-and-models) teammates, and [workflow](/docs/en/workflows) agents that aren't assigned a model another way. Accepts an alias such as `haiku` or a full model name. A per-invocation model or a definition's `model` field, including `inherit`, takes precedence. To change that, set [`CLAUDE_CODE_SUBAGENT_MODEL_FORCE`](/docs/en/sub-agents#run-every-subagent-on-one-model) |

On third-party providers, [Customize pinned model display and capabilities](#customize-pinned-model-display-and-capabilities) describes what a pinned model's row in the `/model` picker shows.

Note: `ANTHROPIC_SMALL_FAST_MODEL` is deprecated in favor of
`ANTHROPIC_DEFAULT_HAIKU_MODEL`.

## Pin models for third-party deployments

Pin model versions before rolling out Claude Code on [Amazon Bedrock](/docs/en/amazon-bedrock), [Google Cloud's Agent Platform](/docs/en/google-vertex-ai), [Microsoft Foundry](/docs/en/microsoft-foundry), [Claude Platform on AWS](/docs/en/claude-platform-on-aws), or [Claude Models on Google Cloud (Anthropic managed)](/docs/en/claude-models-on-google-cloud-anthropic-managed). Pinning lets you control when your users move to a new model.

Without pinning, Claude Code uses model aliases such as `fable`, `opus`, `sonnet`, and `haiku` that resolve to a built-in default model ID for each provider. That default can lag the newest Anthropic release, and the model it points to may not yet be enabled in a user's account. When the default is unavailable:

* **Amazon Bedrock and Google Cloud's Agent Platform**: after a [startup check](/docs/en/amazon-bedrock#startup-model-checks), users see a notice and the session falls back to an earlier version of the default model. When the default is an Opus model and no Opus version is available, the session falls back to the default Sonnet model.
* **Microsoft Foundry**: Claude Code switches to an older model or the request fails.

On Amazon Bedrock and Google Cloud's Agent Platform, a user who starts the session on a specific Sonnet or Opus version, for example with `--model`, `ANTHROPIC_MODEL`, or the `model` setting, pins that version as the session's default for the matching alias: the startup check skips the built-in default it replaces and shows no fallback notice. Before v2.1.211, the check ran and could show a notice even when a session model was explicitly configured.

> [!WARNING]
>
> If you use [Google Cloud's Agent Platform](https://docs.cloud.google.com/gemini-enterprise-agent-platform/models/partner-models/claude/sonnet-4-5), [Microsoft Foundry, Claude Platform on AWS, or Claude Models on Google Cloud (Anthropic managed)](https://platform.claude.com/docs/en/about-claude/model-deprecations), move off Sonnet 4.5. The model has retired on these platforms, so update your configuration:
>
> * **On any Claude Code version**: replace Sonnet 4.5 wherever your configuration names it, such as in the `ANTHROPIC_DEFAULT_SONNET_MODEL` or `ANTHROPIC_MODEL` environment variable, the `--model` flag, or the `availableModels` allowlist.
> * **Before Claude Code v2.1.332, on Agent Platform or Microsoft Foundry**: the `sonnet` alias resolves to Sonnet 4.5, and so does the default model on Microsoft Foundry. Set the `ANTHROPIC_DEFAULT_SONNET_MODEL` environment variable to a newer model such as `claude-sonnet-5`, or on Microsoft Foundry to the newer model's deployment name. Set the `ANTHROPIC_DEFAULT_OPUS_MODEL` environment variable too, or the default model on Agent Platform can become the Sonnet model you set.
>   * If an enforced `availableModels` list has `sonnet` and no Opus, put the newer model's ID there in its place.
>
> Requests to Sonnet 4.5 on these platforms fail, including background tasks.

Use the following environment variables with version-specific model IDs for your provider:

| Provider | Example |
| :- | :- |
| Amazon Bedrock | `export ANTHROPIC_DEFAULT_OPUS_MODEL='us.anthropic.claude-opus-4-8'` |
| Google Cloud's Agent Platform | `export ANTHROPIC_DEFAULT_OPUS_MODEL='claude-opus-4-8'` |
| Microsoft Foundry | `export ANTHROPIC_DEFAULT_OPUS_MODEL='claude-opus-4-8'` |

Apply the same pattern for `ANTHROPIC_DEFAULT_FABLE_MODEL`, `ANTHROPIC_DEFAULT_SONNET_MODEL`, and `ANTHROPIC_DEFAULT_HAIKU_MODEL`. For current and legacy model IDs across all providers, see [Models overview](https://platform.claude.com/docs/en/about-claude/models/overview). To upgrade users to a new model version, update these environment variables and redeploy.

### Context window for a pinned model ID

The [context window](#extended-context) for a pinned model ID depends on which model Claude Code matches the ID to. For example, an ID matches when it contains the model's Anthropic API ID, as `us.anthropic.claude-opus-4-8` does, or when a [`modelOverrides`](#override-model-ids-per-version) entry maps the model to it.

These are the default windows for each kind of ID:

* **An ID matched to a model with a native 1M window, such as Opus 4.8 or Sonnet 5**: 1M
* **An ID matched to another model**: 200K. For Opus 4.6 or Sonnet 4.6, append `[1m]` to the ID to get 1M.
* **An ID that Claude Code can't match to a model**: 1M. If the model behind the ID accepts less, [set the real window](#correct-the-window-for-a-gateway-or-custom-model-id). Before v2.1.323, Claude Code assumed 200K by default, so on those versions append `[1m]` to the ID if the model accepts 1M.

This example pins Opus 4.6 with the 1M context window:

```bash theme={null}
export ANTHROPIC_DEFAULT_OPUS_MODEL='claude-opus-4-6[1m]'
```

These rules apply to the `[1m]` suffix:

* Claude Code strips the suffix before sending the model ID to your provider.
* Only append `[1m]` when the underlying model [supports 1M context](https://platform.claude.com/docs/en/build-with-claude/context-windows#context-window-sizes-by-model).
* To get the 1M window on Amazon Bedrock, Google Cloud's Agent Platform, or Microsoft Foundry, add the suffix in each variable that names Opus 4.6 or Sonnet 4.6.

To reach the 1M window without adding the suffix to `ANTHROPIC_DEFAULT_OPUS_MODEL`, your users run `/model opus[1m]`, and Claude Code applies the suffix to the model the variable names. `/model sonnet[1m]` works the same way.

### Add provider model IDs to an `availableModels` allowlist

[`availableModels`](#restrict-model-selection) filtering matches on a model alias such as `opus`, a version prefix such as `claude-opus-4-8`, or the full provider-form model ID. Provider-specific prefixes such as `us.anthropic.` are not stripped, so to allow a specific model, map it through [`modelOverrides`](#override-model-ids-per-version) or list its full provider-form ID:

* **Google Cloud's Agent Platform**: when the ID Claude Code requests carries an `@` date, such as `claude-sonnet-4-5@20250929`, include the date in your allowlist entry. On its own, `claude-sonnet-4-5` doesn't match that ID under either [`availableModelsMatch`](/docs/en/settings-reference#availablemodelsmatch) setting.
* **Pinned models**: list the value you set in the model's `ANTHROPIC_DEFAULT_*_MODEL` variable

Any `[1m]` suffix is stripped from both the allowlist entry and the requested model before matching.

#### Hide older versions of a pinned model

On Amazon Bedrock and Google Cloud's Agent Platform, the `/model` picker can list versions older than the one you pin with an `ANTHROPIC_DEFAULT_*_MODEL` variable. For example, if you pin `us.anthropic.claude-opus-4-8` on Amazon Bedrock, users on Claude Code v2.1.345 or later can also select **Opus 4.7** or **Opus 4.6 (1M context)**. The older versions can include ones you haven't enabled with your provider.

By default, the picker hides the row for each newer version of the pinned model unless the session is using that version or started on it. To hide the older versions too, add the [`modelPicker`](/docs/en/settings-reference#modelpicker) key to your [managed settings](/docs/en/managed-settings) with its `replaceBuiltInOptions` field set to `true`. Then list the rows to show in the `options` field:

* **Pinned models**: use the [alias](#model-aliases), such as `opus`
* **Other models**: use your provider's model ID
* **Fallbacks**: to keep [automatic model fallback](#automatic-model-fallback) working, add your provider's IDs for the fallback versions. For example, add versions 4.8, 5, and 5.5 if you haven't pinned Opus, and versions 5 and 5.5 if you haven't pinned Sonnet.

This example hides the older versions in a deployment that pins Fable, Opus, Sonnet, and Haiku:

```json theme={null}
{
  "modelPicker": {
    "replaceBuiltInOptions": true,
    "options": [
      { "model": "fable" },
      { "model": "opus" },
      { "model": "sonnet" },
      { "model": "haiku" }
    ]
  }
}
```

To confirm the change, run `/model` in a new session. The picker shows the **Default** row, rows from your list such as **opus**, and any other model the session is using.

Users can still select a hidden model by its ID, for example with the `--model` flag. To block one, see [Restrict model selection](#restrict-model-selection).

### Customize pinned model display and capabilities

When you pin a model on a third-party provider, its row in the `/model` picker shows the model's name by default if Claude Code recognizes the pinned ID, and the raw ID otherwise:

* **Recognized**: the exact ID of a model Claude Code knows, such as its Anthropic API ID or your provider's or gateway's form of it, with or without the `[1m]` suffix. Pin `us.anthropic.claude-sonnet-4-5-20250929-v1:0` and the row reads `Sonnet 4.5`.
* **Not recognized**: any other ID, such as an application inference profile ARN or a model version Claude Code doesn't know, unless a [`modelOverrides`](#override-model-ids-per-version) entry maps a model to that ID. On Microsoft Foundry, deployment names are user-defined, so Claude Code never recognizes a pinned ID there, mapped or not, and the row shows the deployment name by default.

When a row shows the model's name, its default description includes the pinned ID.

You can set the display name and description yourself and declare capabilities with companion environment variables for each pinned model. These variables take effect on third-party providers such as Amazon Bedrock, Google Cloud's Agent Platform, and Microsoft Foundry. The `_NAME` and `_DESCRIPTION` variables also take effect when `ANTHROPIC_BASE_URL` points to an [LLM gateway](/docs/en/llm-gateway).

| Environment variable | Description |
| - | - |
| `ANTHROPIC_DEFAULT_OPUS_MODEL_NAME` | Display name for the pinned Opus model in the `/model` picker. When not set, the row shows the model's name if Claude Code recognizes the pinned ID, and the pinned ID otherwise |
| `ANTHROPIC_DEFAULT_OPUS_MODEL_DESCRIPTION` | Display description for the pinned Opus model in the `/model` picker. When not set, the row shows a default description that begins `Custom Opus model` |
| `ANTHROPIC_DEFAULT_OPUS_MODEL_SUPPORTED_CAPABILITIES` | Comma-separated list of capabilities the pinned Opus model supports |

The same `_NAME`, `_DESCRIPTION`, and `_SUPPORTED_CAPABILITIES` suffixes are available for `ANTHROPIC_DEFAULT_SONNET_MODEL`, `ANTHROPIC_DEFAULT_HAIKU_MODEL`, `ANTHROPIC_DEFAULT_FABLE_MODEL`, and `ANTHROPIC_CUSTOM_MODEL_OPTION`.

Claude Code enables features like [effort levels](#adjust-effort-level) and [extended thinking](#extended-thinking) by matching the model ID against known patterns. Provider-specific IDs such as Amazon Bedrock ARNs or custom deployment names often don't match these patterns, leaving supported features disabled. Set `_SUPPORTED_CAPABILITIES` to tell Claude Code which features the model actually supports:

| Capability value | Enables |
| - | - |
| `effort` | [Effort levels](#adjust-effort-level) and the `/effort` command |
| `xhigh_effort` | The `xhigh` effort level |
| `max_effort` | The `max` effort level |
| `thinking` | [Extended thinking](#extended-thinking) |
| `adaptive_thinking` | Adaptive reasoning that dynamically allocates thinking based on task complexity |
| `interleaved_thinking` | Thinking between tool calls |

When `_SUPPORTED_CAPABILITIES` is set, Claude Code enables the listed capabilities and disables the unlisted ones for the matching pinned model. When the variable is unset, Claude Code falls back to built-in detection based on the model ID.

This example pins Opus to an Amazon Bedrock custom model ARN, sets a friendly name, and declares its capabilities:

```bash theme={null}
export ANTHROPIC_DEFAULT_OPUS_MODEL='arn:aws:bedrock:us-east-1:123456789012:custom-model/abc'
export ANTHROPIC_DEFAULT_OPUS_MODEL_NAME='Opus via Bedrock'
export ANTHROPIC_DEFAULT_OPUS_MODEL_DESCRIPTION='Opus 4.7 routed through a Bedrock custom endpoint'
export ANTHROPIC_DEFAULT_OPUS_MODEL_SUPPORTED_CAPABILITIES='effort,xhigh_effort,max_effort,thinking,adaptive_thinking,interleaved_thinking'
```

### Override model IDs per version

On platforms that embed Claude Code and set [`CLAUDE_CODE_PROVIDER_MANAGED_BY_HOST`](/docs/en/env-vars), the host's model configuration takes precedence over managed model settings, while a managed `availableModels` allowlist stays in force unless the host supplies its own; [Exceptions to managed settings precedence](/docs/en/settings#exceptions-to-managed-settings-precedence) says which keys and variables the host overrides.

The family-level environment variables above configure one model ID per family alias. If you need to map several versions within the same family to distinct provider IDs, use the `modelOverrides` setting instead.

`modelOverrides` maps individual Anthropic model IDs to the provider-specific strings that Claude Code sends to your provider's API. When a user selects a mapped model in the `/model` picker, Claude Code uses your configured value instead of the built-in default.

This lets enterprise administrators route each model version to a specific Amazon Bedrock inference profile ARN, Google Cloud's Agent Platform version name, or Microsoft Foundry deployment name for governance, cost allocation, or regional routing.

Set `modelOverrides` in your [settings file](/docs/en/settings#where-settings-live):

```json theme={null}
{
  "modelOverrides": {
    "claude-opus-4-7": "arn:aws:bedrock:us-east-2:123456789012:application-inference-profile/opus-prod",
    "claude-opus-4-6": "arn:aws:bedrock:us-east-2:123456789012:application-inference-profile/opus-46-prod",
    "claude-sonnet-4-6": "arn:aws:bedrock:us-east-2:123456789012:application-inference-profile/sonnet-prod"
  }
}
```

Keys must be Anthropic model IDs as listed in the [Models overview](https://platform.claude.com/docs/en/about-claude/models/overview). For dated model IDs, include the date suffix exactly as it appears there. Unknown keys are ignored.

To stop the `[claude-code:unrecognized_model]` [diagnostic line](/docs/en/errors#unrecognized-model-id-on-a-request) for an ID such as a gateway alias, add an entry with that ID as its value.

Overrides replace the built-in model IDs that back each entry in the `/model` picker. On Amazon Bedrock, `modelOverrides` entries take precedence over any inference profiles that Claude Code discovers automatically at startup. Claude Code passes values that are already provider-native, such as Amazon Bedrock inference profile ARNs or Microsoft Foundry deployment names, to the provider as-is.

#### Use `modelOverrides` with `--model` and `availableModels`

Overrides also apply when you pass an Anthropic model ID directly through `--model`, the `ANTHROPIC_MODEL` environment variable, or an `ANTHROPIC_DEFAULT_*_MODEL` environment variable. Before v2.1.200, `--model` and the environment-variable values reached the provider as-is without going through the override map.

On Amazon Bedrock, Google Cloud's Agent Platform, and [Mantle](/docs/en/amazon-bedrock#use-the-mantle-endpoint), an Anthropic model ID with no `modelOverrides` entry resolves to a provider-specific ID when the provider supports that model version. Mantle supports a subset of versions. For an Anthropic model ID outside that subset, Claude Code sends the raw ID to Mantle without mapping it, unless a `modelOverrides` entry covers it.

`modelOverrides` works alongside `availableModels`. The allowlist is evaluated against the Anthropic model ID, not the override value, so an entry like `"opus"` in `availableModels` continues to match even when Opus versions are mapped to ARNs. When `enforceAvailableModels` is set in managed settings, the enforced Default resolves through `modelOverrides` from [managed settings](/docs/en/managed-settings#how-claude-code-combines-managed-sources) only. An admin's mapping, such as a version pinned to an inference profile ARN, is honored in the enforced Default. Overrides from user or project settings do not affect it.

When `availableModels` is set in [managed settings](/docs/en/managed-settings), only `modelOverrides` from managed settings apply to an Anthropic model ID passed directly through `--model` or the environment variables above. Claude Code ignores overrides in user or project settings for those IDs, and never resolves an ID the managed list excludes through `modelOverrides` from any settings source. This managed-source restriction requires Claude Code v2.1.200 or later. See [Restrict model selection](#restrict-model-selection) for how blocked IDs are handled.

## Version history

This table lists the Claude Code version at which each model alias changed the model it resolves to, newest first.

| Version | Change |
| :- | :- |
| v2.1.354 | `opus` resolves to Opus 5.6 and `sonnet` to Sonnet 5.6. In Claude apps gateway sessions, the aliases resolve to these models only after the gateway [offers them](/docs/en/claude-apps-gateway-config#offer-a-later-opus-or-sonnet). Earlier versions use Sonnet 4.5 on the Amazon Bedrock Invoke API, 4.6 on Claude Platform on AWS, and 5.5 on Claude Models on Google Cloud (Anthropic managed) |
| v2.1.354 | On the Amazon Bedrock Invoke API, [EU and Asia Pacific regions](/docs/en/amazon-bedrock#when-a-default-model-would-run-outside-your-region) can keep Opus 5.5 and Sonnet 4.5 |
| v2.1.354 | `default` resolves to Sonnet 5.6 where it was Sonnet 5.5, such as on Microsoft Foundry. If your account can use Opus 5.6, an Opus default resolves to it on providers where `opus` does |
| v2.1.352 | In Claude apps gateway sessions, `opus` and `sonnet` resolve to versions that [the gateway sets](/docs/en/claude-apps-gateway-config#which-opus-and-sonnet-versions-developers-get) |
| v2.1.332 | `sonnet` resolves to Sonnet 5.5 on Google Cloud's Agent Platform and Microsoft Foundry, and to Sonnet 5 on Mantle alone. `opus` and `default` on Foundry resolve to Opus 5.5 and Sonnet 5.5 |
| v2.1.321 | `fable` resolves to Fable 5.2, except in Claude apps gateway sessions |
| v2.1.321 | `best` resolves to the same model as `opus`. Earlier versions use the model `fable` resolves to, where Fable is available |
| v2.1.293 | `haiku` resolves to Haiku 5.5 on the Anthropic API |
| v2.1.284 | `sonnet` resolves to Sonnet 5.5 on the Anthropic API |
| v2.1.280 | `opus` resolves to Opus 5.5 on the Anthropic API, Claude Platform on AWS, Amazon Bedrock, and Google Cloud's Agent Platform |
| v2.1.280 | `default` resolves to Opus 5.5 on subscription plans and the Anthropic API. Earlier versions use Sonnet on Pro and Team Standard |
| v2.1.257 | `fable` resolves to Fable 5.1, except in Claude apps gateway sessions |
| v2.1.219 | `opus` resolves to Opus 5 on the Anthropic API, Claude Platform on AWS, Amazon Bedrock, and Agent Platform |
| v2.1.207 | `opus` resolves to Opus 4.8 on Claude Platform on AWS, Amazon Bedrock, and Agent Platform |
| v2.1.197 | `sonnet` resolves to Sonnet 5 on the Anthropic API |
| v2.1.154 | `opus` resolves to Opus 4.8 on the Anthropic API |
| Earlier | `opus` resolves to Opus 4.7 on Claude Platform on AWS and to Opus 4.6 on Amazon Bedrock and Agent Platform. `fable` resolves to Fable 5 and `haiku` resolves to Haiku 4.5 on every provider |