# Output styles
Source: https://code.claude.com/docs/en/output-styles

Change Claude Code's role, tone, and response format with a built-in output style such as Concise or Explanatory, or write a custom style.

An output style is a set of instructions that sets Claude's role, tone, and response format for every response in a session. Claude Code includes four built-in styles besides its default, and you can write your own.

Use an output style to change the way Claude responds and works with you for a whole session, so you don't repeat the request in each prompt. For example, a built-in style can make responses shorter, add an explanation of each change, or have Claude start work without asking routine questions. A custom style can also turn Claude into something other than a software engineer, such as a writing assistant or a data analyst.

* To use a built-in style, pick one from the [built-in output styles](#built-in-output-styles) and [switch to it](#change-your-output-style).
* To write your own instructions, [create a custom output style](#create-a-custom-output-style).

> [!NOTE]
>
> An output style gives Claude instructions to follow. It doesn't guarantee that something always happens or never happens. Some needs fit a different feature:
>
> * For what Claude should know about your project, use [CLAUDE.md](/docs/en/memory).
> * For something that has to happen every time, such as formatting after each edit or blocking a command, use a [hook](/docs/en/hooks-guide).
> * For skills, subagents, and the other options, see [Choose between an output style and other features](#choose-between-an-output-style-and-other-features).

## Built-in output styles

Claude Code starts in the [**Default**](#default) style, its standard instructions for completing software engineering tasks. Each of the four other built-in styles keeps those instructions and adds its own.

This table shows what each style changes about a session and when it fits:

| Style | What changes | Use it when |
| :- | :- | :- |
| [Proactive](#proactive) | Claude starts work right away and makes reasonable assumptions rather than asking about routine decisions | You want Claude to keep working through routine decisions, and you'll correct course if an assumption is wrong |
| [Concise](#concise) | Responses lead with the result and leave out preamble, narration, and recaps | Default responses are longer than you want |
| [Explanatory](#explanatory) | Claude adds short `Insight` blocks that explain the choices behind the code it writes | You're getting to know a codebase or want the reasoning along with the change |
| [Learning](#learning) | Claude explains its choices and leaves small pieces of code for you to write yourself | You want hands-on coding practice while the task still gets done |

### Default

Default means no output style is selected. Claude Code adds no style instructions, and Claude works from Claude Code's standard system prompt, which is written for software engineering tasks.

`default` appears in the `/output-style` list with the other styles, so you [select it the same way](#change-your-output-style).

### Proactive

In the Proactive style, Claude starts implementing as soon as you send a task. It makes reasonable assumptions about routine decisions rather than stopping to ask, and it doesn't switch to plan mode unless you ask for a plan. You can redirect it at any point.

The style's instructions also tell Claude to check with you in the conversation before an action that deletes data or changes a shared or production system. That check is an instruction Claude follows and is separate from permission prompts.

Switching to the Proactive style doesn't change your [permission mode](/docs/en/permission-modes). Your permission mode still decides which tool calls run without asking you, so permission prompts appear the same way they did before you switched.

### Concise

In the Concise style, the first sentence of a response states what happened or what the answer is. Claude leaves out the lead-in, the step-by-step narration, and the closing recap, and answers a simple question in one to three sentences. It does the engineering work as thoroughly as in the Default style.

Claude still writes at full length in these cases:

* **Anything you ask for**: when you ask for an explanation or more detail, Claude answers in full.
* **Anything you need in order to act safely**: error reports, failing test output, security warnings, and confirmations for destructive actions keep their complete content.

### Explanatory

In the Explanatory style, Claude does the task the way it does in the Default style and adds short explanations of why it made the choices it made. Each explanation appears in the conversation, before or after the code it's about, in a block labeled `Insight`.

An `Insight` block carries two or three points about your codebase or the code Claude wrote, such as this one after adding an API endpoint:

```text theme={null}
★ Insight ─────────────────────────────────────
- Every route in this repo goes through the withAuth wrapper, so the new endpoint gets session checks without its own middleware.
- Rate limits are set per route in limits.ts, which is why this change adds an entry there rather than a global default.
─────────────────────────────────────────────────
```

### Learning

In the Learning style, Claude adds the same `Insight` blocks as the [Explanatory style](#explanatory) and also asks you to write some of the code. Claude handles routine implementation itself. When it reaches a piece with a real design decision, such as error handling, a data structure, or business logic with more than one valid approach, it leaves a few lines for you.

Claude marks the spot with a `TODO(human)` comment in the file, then sends a request that says what's already built, what to write, and what to weigh:

```text theme={null}
● Learn by Doing

Context: The upload form is in place and calls validateFile() before accepting a file. Size and type checks work for images, but the switch statement has no handling for documents yet.

Your Task: In upload.js, implement the case "document" branch inside validateFile(). Look for TODO(human).

Guidance: Decide on a size limit for documents and whether the file extension has to match the MIME type. Return {valid: boolean, error?: string}.
```

Claude then stops and waits. Write your code at the `TODO(human)` comment and tell Claude when you're done. Claude responds with one `Insight` about your code and continues the task.

## Change your output style

Pick a style with the command, a menu, or a settings file. The command and both menus save your choice to `.claude/settings.local.json` at the [local project level](/docs/en/settings).

* **`/output-style` command**: run `/output-style <style>` to switch, for example `/output-style concise`. With no argument, the command lists the styles you can pick and marks the current one.

  The command also works in [non-interactive mode](/docs/en/headless) and Agent SDK sessions, and from the mobile app or web via [Remote Control](/docs/en/remote-control#limitations), where you can list and select only [built-in styles](#built-in-output-styles). Requires Claude Code v2.1.269 or later.
* **Terminal menu**: run `/config` and select **Output style** to pick a style from a menu.
* **VS Code extension**: open the [command menu](/docs/en/vs-code-settings#command-menu) with `/` and select **Output styles** to pick a style, including your custom styles. Requires Claude Code v2.1.257 or later.
* **Desktop app**: set the `outputStyle` field in a settings file, for example `.claude/settings.local.json`, the file the terminal menu writes. When you run `/config` there, Claude Code [opens **Settings > Code** or **Settings > Claude Code**](/docs/en/desktop#what’s-not-available-in-desktop) rather than a menu.

To set a style without the menu, edit the `outputStyle` field directly in a settings file:

```json theme={null}
{
  "outputStyle": "Explanatory"
}
```

In the `outputStyle` field, match the letter case of the style's name, such as `Proactive`, `Concise`, `Explanatory`, or `Learning`. The `/output-style` command ignores case.

To make a style your default across projects, set `outputStyle` in `~/.claude/settings.json`. A project's own settings files [take precedence](/docs/en/settings#settings-precedence) over that value.

When you switch styles mid-session, Claude uses the new style starting with your next message. For what that first message costs in prompt caching, see [Changing output style](/docs/en/prompt-caching#changing-output-style). Before v2.1.251, the new style applied only after you ran `/clear` or started a new session.

## Create a custom output style

A custom output style is a Markdown file: frontmatter for metadata, then the instructions for Claude.

In the VS Code extension, you can also create the file from the [**Output styles** menu](/docs/en/vs-code-settings#command-menu) rather than writing it yourself. This requires Claude Code v2.1.261 or later.

**1. Create a Markdown file**

Save it at one of three levels. The file name becomes the style name unless you set `name` in the frontmatter.

* User: `~/.claude/output-styles`
* Project: `.claude/output-styles`
* Managed policy: `.claude/output-styles` inside the [managed settings directory](/docs/en/managed-settings#delivery-mechanisms)

Project output styles load from every `.claude/output-styles/` between the working directory and the repository root. When more than one of these nested directories defines a style with the same name, Claude Code uses the one closest to the working directory.

**2. Add frontmatter and instructions**

Decide whether to keep Claude Code's software engineering instructions. Set `keep-coding-instructions: true` if you're changing how Claude communicates but still want it coding the same way. Leave it out if Claude won't be doing software engineering.

This example leads every explanation with a diagram while keeping Claude's coding behavior:

```markdown theme={null}
---
name: Diagrams first
description: Lead every explanation with a diagram
keep-coding-instructions: true
---

When explaining code, architecture, or data flow, start with a Mermaid diagram showing the structure, then explain in prose.

## Diagram conventions

Use `flowchart TD` for control flow and `sequenceDiagram` for request paths. Keep diagrams under 15 nodes.
```

**3. Switch to your style**

Run `/output-style <style>` in the terminal, or run `/config` and select your style under **Output style**. Claude uses the new style starting with your next message. In the terminal, Claude Code reads style files when it starts, so if you create or edit one during a running session, restart Claude Code to pick up the change.

[Plugins](/docs/en/plugins/components#themes-and-output-styles) can also ship output styles in an `output-styles/` directory.

### Frontmatter reference

Configure an output style with YAML [frontmatter](/docs/en/glossary#frontmatter) between `---` markers at the top of the file. All fields are optional, and field names use lowercase words separated by hyphens. A misspelled field is ignored without an error. If the YAML doesn't parse, the style still loads under its file name with no fields set; run `claude --debug` to see the parse error.

| Field | Required | Description |
| :- | :- | :- |
| `name` | No | Name of the output style, shown in the `/config` picker. Default: the file name |
| `description` | No | Description of the output style, shown in the `/config` picker |
| `keep-coding-instructions` | No | Set to `true` to keep Claude Code's section of built-in software engineering instructions, which only the full system prompt includes, alongside your style. See [How output styles work](#how-output-styles-work). Default: `false` |
| `force-for-plugin` | No | Plugin output styles only. Set to `true` to apply this style automatically whenever the plugin is enabled. Overrides the user's `outputStyle` setting. If multiple enabled plugins set this, Claude Code uses the first one loaded. Default: `false` |

## Choose between an output style and other features

An output style applies to every response in a session. It's an instruction Claude follows, so nothing enforces it. When what you want is narrower than every response, or has to happen without fail, another feature fits better.

This table matches what you want to the feature that does it:

| You want | Use | Why it fits |
| :- | :- | :- |
| Every response in a certain voice, length, or format, or Claude in a different role | An output style | It applies to the whole session, and you switch styles with one command |
| Claude to know your project's conventions, commands, and structure | [CLAUDE.md](/docs/en/memory) | It holds what Claude should know about the codebase, and it stays loaded whichever style you pick |
| Instructions for one kind of task, such as a release checklist or a review procedure | A [skill](/docs/en/skills) | Claude loads it only when you invoke it or the task matches, so it doesn't shape unrelated responses |
| Something to happen every time without exception, such as formatting after each edit or blocking a command | A [hook](/docs/en/hooks-guide) | Claude Code runs a hook itself at a lifecycle event, so it doesn't depend on Claude following an instruction |
| A helper with its own instructions, model, and tools for a focused task | A [subagent](/docs/en/sub-agents) | It runs in a separate context with its own system prompt and returns a summary to your conversation |
| An addition to Claude's instructions that you pass when you start Claude Code | [`--append-system-prompt`](/docs/en/cli-reference#system-prompt-flags) | It appends to the system prompt without removing anything |

These features combine. For example, you can use CLAUDE.md for what Claude should know, an output style for how it responds, and a hook for anything that has to be guaranteed. [Extend Claude Code](/docs/en/features-overview) compares the rest of the extension features.

## How output styles work

An output style changes the instructions Claude Code gives Claude. Claude Code uses either its full system prompt or a shorter one, and the [`CLAUDE_CODE_SIMPLE_SYSTEM_PROMPT`](/docs/en/env-vars#variables) entry lists which models get each:

* **Full system prompt**: a custom style omits Claude Code's section of built-in software engineering instructions unless its [`keep-coding-instructions`](#frontmatter) field is `true`
* **Shorter system prompt**: it doesn't include that section, so the field has no effect. To rely on the field, set `CLAUDE_CODE_SIMPLE_SYSTEM_PROMPT` to `0`, which selects the full prompt on any model

Output styles apply to the main conversation and to a [fork](/docs/en/sub-agents#fork-the-current-conversation), which inherits the parent's whole conversation and system prompt. Other [subagents run their own system prompt](/docs/en/sub-agents#what-loads-at-startup), so styles don't change how they respond.

A style's instructions add input tokens, though prompt caching reduces this cost after the first request in a session. The built-in Explanatory and Learning styles produce longer responses than Default by design, which increases output tokens.

## Related resources

* [Settings](/docs/en/settings): where the `outputStyle` field lives and how settings precedence works
* [Permission modes](/docs/en/permission-modes): how the Proactive style compares to auto mode
* [Plugins](/docs/en/plugins/overview): package and distribute output styles alongside skills, hooks, and agents
* [Debug your configuration](/docs/en/debug-your-config): diagnose why an output style isn't taking effect