# Self-hosted Agent Proxy
Source: https://code.claude.com/docs/en/self-hosted-agent-proxy

Understand the self-hosted Agent Proxy for self-hosted sessions: how requests flow through it, where credentials come from, and its main limits.

A self-hosted Agent Proxy is a proxy you run in your own network, between the Claude Code sessions in your [self-hosted environment](/docs/en/self-hosted-environments) and the services they call. With it, sessions on your self-hosted [runners](/docs/en/self-hosted-environments#key-concepts) can use the [Claude Tag bundles](https://claude.com/docs/claude-tag/concepts/glossary#bundle) on claude.ai that [apply to them](#which-sessions-get-bundle-credentials). A bundle is a named set of access, such as connectors and allowed domains, that you create in Claude Tag.

The proxy checks a session's requests with Anthropic before it forwards them. When Anthropic allows a request, the proxy adds the credential that your organization saved for the request's host and forwards the request. Your sessions can then use your internal APIs and tools without being given your services' credentials. To set up the proxy, see [Set up the self-hosted Agent Proxy](/docs/en/self-hosted-agent-proxy-setup).

The proxy is in public beta, needs [Claude Tag set up](/docs/en/self-hosted-agent-proxy-setup#what-setup-needs), and isn't available with [restricted compliance settings](#bundle-and-compliance-limits-of-the-agent-proxy), such as [HIPAA](/docs/en/legal-and-compliance#healthcare-compliance-baa). Self-hosted environments' [availability limits](/docs/en/self-hosted-environments#availability-and-limitations) apply. The proxy is available in Anthropic's [supported regions](https://www.anthropic.com/supported-countries). The self-hosted Agent Proxy is separate from [Agent Proxy](https://claude.com/docs/claude-tag/concepts/agent-identity#agent-proxy), which Anthropic runs for Anthropic-hosted environments.

## How the self-hosted Agent Proxy works

A self-hosted Agent Proxy adds a fourth part to the environment, runners, and sessions of a [self-hosted environment](/docs/en/self-hosted-environments#how-self-hosted-environments-work).

By default, the runner [registers](/docs/en/self-hosted-agent-proxy-deploy#how-runners-register-through-the-agent-proxy) and polls through the proxy. Claude Code on the runner sends the session's requests to the proxy, Anthropic API calls included. The proxy needs a machine or a Kubernetes pod of its own in your network, separate from every runner. A session can reach whatever its runner's [egress rule](/docs/en/self-hosted-agent-proxy-setup#apply-the-runner-egress-rule) allows, so limit that rule to the proxy.

This diagram shows where each part runs, including the optional [orchestrator](/docs/en/self-hosted-environments-configuration#on-demand-runners) that starts on-demand runners, and what goes to Anthropic:

![Diagram of a self-hosted environment with an Agent Proxy: runners and their sessions send their requests to the proxy, which checks them with Anthropic, forwards API calls to Anthropic, and forwards allowed requests to the hosts that sessions call. An optional orchestrator starts runners and polls Anthropic directly.](https://mintcdn.com/claude-code/YB7cfQ3GGHWloF2k/images/self-hosted-agent-proxy-pieces.svg?fit=max\&auto=format\&n=YB7cfQ3GGHWloF2k\&q=85\&s=9fdd7f88abf431cc9e306eb6ea9058b5)

### Path of a session's request through the Agent Proxy

When a session sends a request through the Agent Proxy, the request goes through these steps:

1. The proxy decrypts the request with its interception certificate authority (CA), which your sessions trust.
2. If you installed a [request hook](/docs/en/self-hosted-agent-proxy-hooks#request-hooks), the hook can block or answer the request first.
3. The proxy sends Anthropic a [check](/docs/en/self-hosted-agent-proxy-data#request-details-in-each-check) that describes the request, and Anthropic answers what the proxy should do with it.
4. For a request that Anthropic allows, the proxy adds the credential for the request's host, if one is set up, and forwards the request to the host from your network. Apart from [Anthropic hosts allowed by default](/docs/en/self-hosted-agent-proxy-reference#anthropic-hosts-allowed-by-default), a session's request to a host that no bundle or [directly added connector or domain](#which-sessions-get-bundle-credentials) allows is refused. That includes HTTPS git clones, unless they use [Anthropic-managed git](/docs/en/self-hosted-environments-deploy#use-the-anthropic-git-proxy).

[Connections to the Anthropic API](/docs/en/self-hosted-agent-proxy-data#api-calls-through-the-agent-proxy) and [GitHub traffic with Anthropic-managed git](/docs/en/self-hosted-agent-proxy-data#github-traffic-the-proxy-relays) skip some of these steps.

The proxy runs in your network, but some data from your sessions' requests reaches Anthropic. For a data flow diagram and the details, see [What the self-hosted Agent Proxy sends to Anthropic](/docs/en/self-hosted-agent-proxy-data).

## Where the Agent Proxy gets credentials

The Agent Proxy adds a credential to a session's request from its secrets file, its own cloud identity, or credentials saved in your organization's settings:

* **The proxy's secrets file**: a YAML file on the proxy's machine. A credential in claude.ai names an entry with a [secret reference](/docs/en/self-hosted-agent-proxy-credentials#secret-references). To set one up, follow [Use a secret reference](/docs/en/self-hosted-agent-proxy-credentials#use-a-secret-reference).
* **The proxy's own cloud identity**: on AWS or Google Cloud, the proxy can sign requests or get tokens as the identity of the machine or pod it runs on. To limit what sessions can do with that identity, see [Cloud identity for the self-hosted Agent Proxy](/docs/en/self-hosted-agent-proxy-credentials#cloud-identity-for-the-self-hosted-agent-proxy).
* **Your organization's settings**: credentials you save in a bundle in [**Organization settings > Claude Tag**](https://claude.ai/admin-settings/claude-tag).

Anthropic stores a secret when you save the secret itself, or sign in to a service with OAuth, in your organization's settings. For which secrets and tokens pass between Anthropic and the proxy, see [Credentials with a self-hosted Agent Proxy](/docs/en/self-hosted-agent-proxy-data#credentials-with-a-self-hosted-agent-proxy).

Sessions can use whatever a saved credential can reach. If a service repeats a credential in its response, the session can also read it. Calls that use the proxy's cloud identity can return secrets or credentials to the session, so keep [secret stores and other risky hosts](/docs/en/self-hosted-agent-proxy-credentials#hosts-to-keep-out-of-a-cloud-identity-entry) out of that identity's secrets file entry. Save narrowly scoped, short-lived tokens.

For GitHub, save a token without admin rights:

* **GitHub tokens**: save a fine-grained or GitHub App token without administration permissions.
* **Classic GitHub tokens**: if you save one, it should come from a bot account that isn't a repository, organization, or site admin.

Keep the Anthropic API's host, `api.anthropic.com`, out of the allowed domains and credentials in your bundles, including through a wildcard such as `*.anthropic.com`. Otherwise, requests to it can fail with repeated 401s.

### Which sessions get bundle credentials

A session can use a bundle only where the bundle applies. To choose where a bundle applies, open it from the **Bundles** tab under **Claude's access** in [**Organization settings > Claude Tag**](https://claude.ai/admin-settings/claude-tag), and use the switches under **Where it applies**:

* **Slack, a workspace, or a channel**: the bundle reaches Claude Tag sessions there. See [where a bundle applies](https://claude.com/docs/claude-tag/admins/attach-to-scope#choose-where-a-bundle-applies). By default, Slack users there don't need a Claude account to ask Claude to use the bundle. To limit who can use Claude in Slack, see [Restrict who can use Claude](https://claude.com/docs/claude-tag/admins/restrict-access#restrict-who-can-use-claude).
* **Everywhere**: the bundle also reaches other cloud sessions, such as those started at claude.ai/code. It reaches cloud sessions in Anthropic-hosted environments too.
* **PR Steward**: PR Steward gets a bundle's credentials only when [its switch is on](/docs/en/pr-steward-setup#give-pr-steward-credentials-from-a-claude-tag-bundle).

A connector or domain that an admin [adds directly to Slack, a workspace, or a channel](https://claude.com/docs/claude-tag/admins/attach-to-scope#add-a-single-connector-repository-plugin-or-skill) also reaches Claude Tag sessions there, without a bundle. A connector with access set at **Everywhere**, under **Assign access** on its page, also reaches other cloud sessions. Count these too when you check what sessions can reach.

## Limits of the self-hosted Agent Proxy

Check these limits before you move sessions behind the Agent Proxy, starting with what a session can still reach and send:

* **Paths around the proxy**: the proxy doesn't stop sessions from reaching the Anthropic API directly wherever their [egress rule](/docs/en/self-hosted-agent-proxy-setup#apply-the-runner-egress-rule) allows it, or from reading the secret that a runner starts with. To plan for each path, see [Paths a session keeps around the Agent Proxy](/docs/en/self-hosted-agent-proxy-deploy#paths-a-session-keeps-around-the-agent-proxy).
* **Data sessions send out**: a session can send anything it has read, such as your code or an API response, to any host it can reach, including every host that your bundles allow. Allow only the hosts, methods, and paths that sessions need. Some [Anthropic hosts are allowed by default](/docs/en/self-hosted-agent-proxy-reference#anthropic-hosts-allowed-by-default), and you can block requests to them. To block requests by their content, use a [request hook](/docs/en/self-hosted-agent-proxy-hooks#request-hooks), within [its limits](/docs/en/self-hosted-agent-proxy-hooks#rules-for-a-request-hook).

### Bundle and compliance limits of the Agent Proxy

Check your bundles and your organization's compliance settings against these limits of the Agent Proxy:

* **Restricted compliance settings**: the proxy isn't available to organizations with [HIPAA enabled](/docs/en/legal-and-compliance#healthcare-compliance-baa), [customer-managed encryption keys](https://platform.claude.com/docs/en/manage-claude/cmek) (CMEK), or FERPA settings, which [Claude for Teachers](https://support.claude.com/en/articles/15926041-claude-for-teachers-your-data-and-our-terms) organizations have. [Zero Data Retention](/docs/en/zero-data-retention), [BAA](/docs/en/legal-and-compliance#healthcare-compliance-baa), and CMEK agreements don't cover the self-hosted Agent Proxy. Self-hosted environments' [availability limits](/docs/en/self-hosted-environments#availability-and-limitations) also apply, including for Zero Data Retention. If your organization's compliance settings block the proxy, requests fail with a 403 or a 503. Contact your Anthropic account team.
* **Bundles for one environment**: when a bundle's [**Everywhere** switch](#which-sessions-get-bundle-credentials) is on, you can't limit the bundle to the sessions of one self-hosted environment.
* **Credential types**: Claude can't use Claude Tag's [federated connections](https://claude.com/docs/claude-tag/admins/federated-access/limits#where-federated-connections-work) or [**Body parameter**](https://claude.com/docs/claude-tag/admins/connections/custom#credential-types) credentials through the proxy.

### Tool and protocol limits of the Agent Proxy

Check which of your sessions' tools and protocols work through the Agent Proxy:

* **Git and GitHub**: through the proxy, git over SSH and GitHub's GraphQL API don't work, and other git and GitHub access needs setup. See [Git and GitHub limits behind a self-hosted Agent Proxy](/docs/en/self-hosted-agent-proxy-deploy#git-and-github-limits-behind-a-self-hosted-agent-proxy).
* **Direct connections and certificate checks**: the [runner egress rule](/docs/en/self-hosted-agent-proxy-setup#apply-the-runner-egress-rule) blocks programs that connect without the proxy, such as database clients and tools that ignore the session's proxy settings. The proxy decrypts HTTPS, so a tool with a trust store of its own needs [the proxy's CAs](/docs/en/self-hosted-agent-proxy-setup#trust-the-cas-of-a-self-hosted-agent-proxy) added.
* **gRPC and WebSockets**: WebSockets to hosts other than the Anthropic API fail through the proxy. gRPC clients, such as some Google Cloud client libraries and Claude Code's `grpc` telemetry export, fail too. Use a library's REST transport where available. For telemetry, set the [`OTEL_EXPORTER_OTLP_PROTOCOL`](/docs/en/monitoring-usage#common-configuration-variables) variable to `http/protobuf` and `OTEL_EXPORTER_OTLP_ENDPOINT` to your collector's HTTP endpoint. [Allow `POST` to its host and port](https://claude.com/docs/claude-tag/admins/add-connections#add-a-domain) in a [bundle that applies to your sessions](#which-sessions-get-bundle-credentials).
* **API tracing**: if you use [OpenTelemetry tracing for the Claude API](https://platform.claude.com/docs/en/manage-claude/opentelemetry), your traces can miss model calls from sessions behind the proxy. Use [Claude Code monitoring](/docs/en/monitoring-usage) for these sessions.

### Other limits of the Agent Proxy

Check your network and environments against these limits of the Agent Proxy:

* **Runner versions**: once an environment has an [Agent Proxy key](/docs/en/self-hosted-agent-proxy-data#secrets-and-data-in-each-part-of-a-proxy-setup), its sessions on an outdated Claude Code can fail, even on runners that don't use the proxy. [Update all the environment's runners](/docs/en/self-hosted-agent-proxy-setup#issue-and-place-the-agent-proxy-key) before you issue the key.
* **Corporate egress proxies**: forwarded session traffic and OAuth 2.0 token requests ignore `HTTPS_PROXY`, so the proxy's machine needs a [direct route](/docs/en/self-hosted-agent-proxy-reference#plan-the-agent-proxy%E2%80%99s-network) to the hosts that those requests go to, including the Anthropic API.
* **IPv6-only networks**: the proxy can't connect to IPv4-only hosts that your network reaches through NAT64.
* **Work in other environments**: Anthropic [refuses some built-in session tool calls](/docs/en/self-hosted-agent-proxy-troubleshooting#built-in-session-tool-calls-refused-behind-an-agent-proxy) that send work outside the session's environment, such as starting a session in an Anthropic-hosted environment.

## Related resources

* [Set up the self-hosted Agent Proxy](/docs/en/self-hosted-agent-proxy-setup): prerequisites, the setup steps, and pointing runners at the proxy
* [What the self-hosted Agent Proxy sends to Anthropic](/docs/en/self-hosted-agent-proxy-data): data flow, request checks, API calls, and GitHub traffic
* [Agent Proxy reference](/docs/en/self-hosted-agent-proxy-reference): settings, exit statuses, files, ports, and refused address ranges
* [Self-hosted environments](/docs/en/self-hosted-environments): how runners, environments, and sessions fit together