# Credentials for the self-hosted Agent Proxy
Source: https://code.claude.com/docs/en/self-hosted-agent-proxy-credentials

Keep credential values on the self-hosted Agent Proxy's side with secret references, and give the proxy its own AWS or Google Cloud identity.

Set up secret references and the secrets file for the [self-hosted Agent Proxy](/docs/en/self-hosted-agent-proxy), and choose where the proxy reads each value. To give the proxy its own AWS or Google Cloud identity, see [Cloud identity for the self-hosted Agent Proxy](#cloud-identity-for-the-self-hosted-agent-proxy).

## Secret references

A secret reference is an optional way to keep a credential's value on the proxy's side rather than in claude.ai. The credential in claude.ai contains only `secret:<id>`, where the id names an entry in the proxy's secrets file. The proxy reads the value from the [source that the entry names](#value-sources-for-a-secrets-file-entry). It adds the value only to requests to that entry's `allowed_hosts`, and refuses any other request that needs it.

On a VM, write each `file:` value on the proxy's machine in your own terminal. You can also keep a value in a [cloud secret manager](#values-from-a-cloud-secret-manager) that the proxy reads.

In Kubernetes, `file:` and `env:` values come from Secrets:

* **A `file:` value**: from a Secret mounted read-only as a whole volume, because a `subPath` mount doesn't update
* **An `env:` value**: from `secretKeyRef`

To keep a Secret current, use your own sync in place of the [root script for other secret managers](#other-secret-managers-through-a-root-script).

## Use a secret reference

To keep a credential's value on the proxy's side, store it there and add an entry for it to the [secrets file](#secrets-file-entries). Then enter the entry's id on claude.ai in place of the value.

### When the form offers secret references

To save a secret reference on claude.ai, you need the **Use secret references from your self-hosted agent proxy** checkbox on the [custom connector form](https://claude.com/docs/claude-tag/admins/connections/custom).

The form shows the checkbox under these conditions:

* You have permission to manage your whole organization. This is wider than the permission that [saving a reference](#where-a-secret-reference-works) needs.
* You're adding a credential to a [Claude Tag bundle](https://claude.com/docs/claude-tag/concepts/glossary#bundle), or replacing a bundle credential's secret.
* One of your organization's self-hosted environments has an [Agent Proxy key](/docs/en/self-hosted-agent-proxy-setup#issue-and-place-the-agent-proxy-key) that isn't revoked or expired.

> [!WARNING]
>
> If you don't see the checkbox, don't type `secret:<id>` into the value field. Text typed there is saved as the secret itself. Check that an Agent Proxy key exists, and ask someone with permission to manage your whole organization to save the credential.

### Set up an example secret reference

These steps send a bearer token to `api.example.com` from an entry with the id `example-api-token`. The stored value is the whole header value, so the commands write `Bearer ` before the token. For other credential types, see [what each secret value contains](#what-each-secret-value-holds).

In the Kubernetes commands, replace `<context>` and `<namespace>` with the proxy's cluster context and namespace.

To set up the reference, follow these steps:

**1. Save the token script on a VM**

In Kubernetes, skip this step.

On the proxy's VM, save this script as `/usr/local/sbin/save-agent-proxy-secret`, owned by root at mode 755:

```bash theme={null}
#!/bin/bash
set -eu
umask 077
DIR=/etc/agent-proxy/secrets
[ -t 0 ] || { echo 'Run this in a terminal' >&2; exit 1; }
install -d -m 755 "$DIR"
read -rs -p 'Token: ' TOKEN
echo
[ -n "$TOKEN" ] || { echo 'No token entered' >&2; exit 1; }
TMP=$(mktemp -p "$DIR")
trap 'rm -f "$TMP"' EXIT
printf 'Bearer %s' "$TOKEN" > "$TMP"
chown agent-proxy:agent-proxy "$TMP"
mv "$TMP" "$DIR/example-api-token"
echo Saved
```

The script replaces the file in one step, so the proxy reads only a whole value.

**2. Store the token on the proxy's side**

Enter the token only when the script or command waits for it, in your own terminal.

> [tab] Linux VM
>
> If `sudo -l` lists `log_input`, `log_ttyin`, or `LOG_INPUT`, `sudo` can record the token. In that case, sign in as root without `sudo`, and run the script without it.
>
> On the proxy's VM, run the script, paste the token, and check that it prints `Saved`:
>
> ```bash theme={null}
> sudo /usr/local/sbin/save-agent-proxy-secret
> ```

> [tab] Kubernetes
>
> In your own Bash terminal, create a Secret that contains the value alone, and paste the token when the command waits:
>
> ```bash theme={null}
> read -rs TOKEN && [ -n "$TOKEN" ] && printf 'Bearer %s' "$TOKEN" | kubectl --context '<context>' -n '<namespace>' create secret generic example-api-token --from-file=example-api-token=/dev/stdin; unset TOKEN
> ```
>
> The command prints `secret/example-api-token created`.

**3. Write the secrets file**

Save the entry as `secrets.yaml`. The entry names where the value is and the host it may go to.

> [tab] Linux VM
>
> The entry names the file that the script wrote:
>
> ```yaml theme={null}
> example-api-token:
>   material: file:/etc/agent-proxy/secrets/example-api-token
>   allowed_hosts: [api.example.com]
> ```
>
> On the proxy's VM, install the file so that the proxy's account can read it but not change it:
>
> ```bash theme={null}
> sudo install -m 640 -o root -g agent-proxy secrets.yaml /etc/agent-proxy/secrets.yaml
> ```

> [tab] Kubernetes
>
> The entry names the path where the pod mounts the Secret:
>
> ```yaml theme={null}
> example-api-token:
>   material: file:/etc/agent-proxy-secrets/example-api-token
>   allowed_hosts: [api.example.com]
> ```
>
> From the folder that contains the file, put it in a ConfigMap:
>
> ```bash theme={null}
> kubectl --context '<context>' -n '<namespace>' create configmap agent-proxy-secrets-file --from-file=secrets.yaml
> ```

**4. Point the proxy at the file and restart it**

If the file doesn't parse, the proxy doesn't start, and a [long outage](/docs/en/self-hosted-agent-proxy-deploy#outages-for-runners-that-register-through-the-agent-proxy) can end running runners. Right after the restart, check that the proxy started.

> [tab] Linux VM
>
> On the proxy's VM, open a drop-in file for the proxy's unit, its systemd service file:
>
> ```bash theme={null}
> sudo systemctl edit agent-proxy
> ```
>
> Add these lines and save:
>
> ```ini theme={null}
> [Service]
> Environment=SELF_HOSTED_AGENT_PROXY_SECRETS_FILE=/etc/agent-proxy/secrets.yaml
> ```
>
> On the proxy's VM, restart the proxy:
>
> ```bash theme={null}
> sudo systemctl restart agent-proxy
> ```

> [tab] Kubernetes
>
> If the pod already sets `fsGroup`, keep it. Otherwise, use a group that only the proxy's user is in.
>
> Add these settings to the proxy's pod spec under your container's name, and roll out the changed pod spec:
>
> ```yaml theme={null}
> spec:
>   securityContext:
>     fsGroup: <proxy-group-id>
>   containers:
>     - name: agent-proxy
>       env:
>         - name: SELF_HOSTED_AGENT_PROXY_SECRETS_FILE
>           value: /etc/agent-proxy-config/secrets.yaml
>       volumeMounts:
>         - name: secrets-file
>           mountPath: /etc/agent-proxy-config
>           readOnly: true
>         - name: secret-values
>           mountPath: /etc/agent-proxy-secrets
>           readOnly: true
>   volumes:
>     - name: secrets-file
>       configMap:
>         name: agent-proxy-secrets-file
>     - name: secret-values
>       projected:
>         defaultMode: 0440
>         sources:
>           - secret:
>               name: example-api-token
> ```
>
> For each further Secret, add another item under `sources`.

**5. Check that the proxy started**

Check that [`/readyz`](/docs/en/self-hosted-agent-proxy-troubleshooting#health-checks-for-the-agent-proxy) answers 200. In Kubernetes, [wait for the rollout](/docs/en/self-hosted-agent-proxy-deploy#wait-for-an-agent-proxy-rollout-to-finish) first. If the proxy doesn't start, look for a `secret config:` line in its log, fix the file, and restart the proxy.

**6. Add a custom connector to a bundle**

Go to [**Organization settings > Claude Tag**](https://claude.ai/admin-settings/claude-tag) and open a bundle that [applies to your runners' sessions](/docs/en/self-hosted-agent-proxy#which-sessions-get-bundle-credentials). Under **What's in it**, click **Add**, choose **Connector**, and select **Custom connector**.

Set **Credential type** to **Bearer**, and make sure the **Use secret references from your self-hosted agent proxy** checkbox is selected.

**7. Save the reference in the connector**

Keep `Authorization` as the header name, and enter `example-api-token` in the **Secret reference** column. The form saves `secret:example-api-token`.

Enter `api.example.com` in the **Allowed websites** field. The host must be both in that field and in the entry's `allowed_hosts`.

**8. Test the reference from a session**

Replace `<path>` with a read-only path on `api.example.com` that answers 401 without the token.

Start a new session on one of your runners, and send it this prompt:

```text wrap theme={null}
Run curl -sS -o /dev/null -w '%{http_code}\n' https://api.example.com/<path> and tell me what it prints.
```

A 200 means the token works. For a 401, check the stored value, its `Bearer ` prefix, and the **Allowed websites** field. For a 403 or 502, see [If Agent Proxy setup fails](/docs/en/self-hosted-agent-proxy-troubleshooting#if-agent-proxy-setup-fails).

To add or fix an entry later, install the new file or replace the ConfigMap, then restart the proxy. In Kubernetes, restart it with `kubectl rollout restart` on its Deployment, and [wait for the rollout](/docs/en/self-hosted-agent-proxy-deploy#wait-for-an-agent-proxy-rollout-to-finish).

### Rotate the token of a secret reference

To rotate the example token, store the new value as in the [setup steps](#set-up-an-example-secret-reference) and repeat the session test. Then revoke the old token and test once more. In Kubernetes, add `--dry-run=client -o yaml` to the command that creates the Secret, and pipe its output to `kubectl replace -f -` with the same context and namespace. Put the flags and the pipe before `; unset TOKEN`.

Before the first test, make sure the proxy uses the new value:

* **A `file:` value**: the proxy picks it up without a restart. In a pod, the file changes after a delay, which can pass a minute, so check its time first. Before you revoke the old token, run `ls -lL /etc/agent-proxy-secrets/example-api-token` in the proxy's container.
* **An `env:` value or a changed secrets file**: restart the proxy.
* **A [cloud secret manager](#values-from-a-cloud-secret-manager) value**: wait 5 minutes.

### Who can send a secrets file entry

A person allowed to edit credentials saved in your organization's settings can make any reference name any entry. That person can have the entry's secret sent, for example in a bearer header, to every host in its `allowed_hosts`. The secrets file doesn't mark what kind of secret each entry contains.

> [!WARNING]
>
> Give each entry the narrowest list of hosts it needs. A wildcard that covers all of AWS also covers endpoints run by other AWS customers, for example their API Gateway or S3 website hosts. An exact host can be shared too, such as `storage.googleapis.com`, where anyone can own a bucket. For that reason, keep in the file only secrets you'd trust to everyone who can edit credentials.

## Where a secret reference works

A secret reference works only in some fields and sessions, and you need a specific permission to save one:

* **Fields**: a bearer header value, a basic password, an OAuth 2.0 client credentials client secret or private key, or an OAuth 2.0 JWT bearer private key. A reference also works for an AWS SigV4 secret access key, and for a Google Cloud service account key and any additional header values saved with it.
* **Other fields and kinds of reference**: Anthropic refuses a reference in any other field, and any other kind of reference such as `file:<path>`, when you save the credential.
* **OAuth 2.0 client credentials**: the form doesn't save a credential whose client secret or private key is a reference when it also has additional headers. One with a resource or additional parameters saves, but each request that uses it is refused.
* **Who saves it**: someone with organization-wide permission to manage [Claude Tag](https://claude.com/docs/claude-tag/overview), the Slack integration. Permission for one Slack channel isn't enough. For who sees the checkbox for a reference, see [When the form offers secret references](#when-the-form-offers-secret-references).
* **Which sessions**: a reference works only for sessions through a self-hosted Agent Proxy.

## Secrets file entries

The secrets file is a YAML file on the Agent Proxy's machine. On a VM, make the secrets file mode 640, `root:agent-proxy`, so the proxy's account can read it but not change it. Set the `SELF_HOSTED_AGENT_PROXY_SECRETS_FILE` environment variable to its path. Each entry has an id of up to 256 letters, digits, `.`, `_`, and `-`.

This entry sends an API token from a file to `api.example.com`:

```yaml theme={null}
example-api-token:
  material: file:/etc/agent-proxy/secrets/example-api-token
  allowed_hosts: [api.example.com]
```

### Hosts a secrets file entry allows

These rules limit where the Agent Proxy sends a secret:

* **`allowed_hosts`**: required. Each item is an exact host with at least one dot, or `*.` and a domain of at least two labels that you control. A bare `*` is refused, and so are wildcards over some shared domains. Don't use a wildcard over a domain where anyone can register a name. This list, not the credential's hosts, decides where a secret may go.
* **Anthropic's hosts**: keep them out of `allowed_hosts`, or the secret, or a Google Cloud ID token the proxy creates, can reach Anthropic.
* **TLS only**: a request that would carry a saved credential over plain HTTP is refused with HTTP 403, and nothing is sent to the host. `allowed_hosts` doesn't limit the port.

Give each entry the narrowest `allowed_hosts` it needs, as [Who can send a secrets file entry](#who-can-send-a-secrets-file-entry) says. To add a best-effort block on S3 and Cloud Storage copies made with an AWS or Google Cloud key, turn on the [`storage` type of block](#block-dangerous-cloud-calls-from-the-proxy%E2%80%99s-identity).

### Value sources for a secrets file entry

These rules cover an entry's `material` field and how the Agent Proxy reads the secrets file:

* **`material`**: the value's source: `file:<path>`, `env:<NAME>`, on AWS `aws-secretsmanager:<arn-or-name>`, or on Google Cloud `gcp-secretmanager:projects/<project>/secrets/<secret>/versions/<version>`. Don't write `inline:`, which puts the value in the file. A `file:` value is read on every request, so changes apply without a restart. An `env:` value is read at start.
* **`env:` on a VM**: keep secret values out of the unit's `Environment=` lines. Use `file:` material, or an `EnvironmentFile=` owned by root with mode 600. In that file, systemd can change values that contain backslashes or quotes, so keep `env:` for simple tokens.
* **Reading**: the proxy reads the secrets file only at start, and doesn't start if the file doesn't parse. It refuses with HTTP 502 each request that needs a value it can't read, or one that's empty or contains control characters.

## What each secret value holds

Store each secret value in the format that its credential type needs, because the Agent Proxy removes trailing newlines and reads the rest as stored:

* **Bearer**: the whole header value, with its prefix, such as `Bearer ` and the token.
* **Basic**: the password alone. The username is typed in the form as plain text, and must not be empty or hold a colon or a control character. The proxy joins the two with a colon and sends `Authorization: Basic`.
* **OAuth 2.0 client credentials**: the client secret. For a client secret or any private key, JWT bearer included, the id's `allowed_hosts` must list both the token URL's host and every host the credential is used for. If either is missing, the proxy refuses the request.
* **A private key**: for client credentials or JWT bearer, the unencrypted key's PEM text, base64-encoded with no line breaks. Use `base64 -w0 <key-file>` on Linux, or `base64 -i <key-file>` on macOS. Use an RSA key of 2048 to 4096 bits in PKCS #1 or PKCS #8 form. Client credentials also accept an EC key on P-256, P-384, or P-521 in SEC 1 or PKCS #8 form.
* **AWS SigV4**: the whole credential as one line of JSON with `access_key_id` and `secret_access_key`, and `session_token` if it has one. For a SigV4 credential that contains a reference, put any session token in this JSON, because the credential saves none.
* **Google Cloud service account key**: the key file, as JSON or base64 on one line. The entry's `allowed_hosts` must list `oauth2.googleapis.com` and the hosts the tokens go to, such as hosts behind Identity-Aware Proxy (IAP), for which the proxy creates ID tokens from the key.

### Enter and check each secret value

Enter each value yourself, not on a command line or in chat. Pass any value longer than a short token, such as a private key's base64 text, from a file or a pipe on standard input. A terminal cuts a typed or pasted line, at 4,095 characters on Linux and at 1,024 on macOS.

Check each value as the proxy's account by its size, or for a private key with `base64 -d <file> | openssl pkey -noout -passin pass:`, not by printing it.

## Values from a cloud secret manager

On AWS or Google Cloud, the Agent Proxy reads values from [AWS Secrets Manager](#aws-secrets-manager-references) or [Google Cloud Secret Manager](#google-cloud-secret-manager-references) itself. For any other secret manager, [copy each secret into a file with a root script](#other-secret-managers-through-a-root-script).

### AWS Secrets Manager references

On AWS, the Agent Proxy reads AWS Secrets Manager itself, with these requirements and limits:

* **The `material` value**: `aws-secretsmanager:<arn-or-name>`, with the secret's ARN, or its name in the region that the `AWS_REGION` variable sets. Add `#<key>` to send one string field of a secret that contains a JSON object.
* **The identity**: on a VM, the instance profile, unless [another source](#where-the-agent-proxy-finds-its-aws-identity) supplies one. In Kubernetes, [give the proxy's pod its own IAM role](#where-the-agent-proxy-finds-its-aws-identity) through EKS Pod Identity or IAM roles for service accounts (IRSA). The identity needs `secretsmanager:GetSecretValue` on those secrets alone, and `kms:Decrypt` on a customer managed key. Any process on the VM can use that identity, so for `aws-secretsmanager:` material, grant it nothing else.
* **With an `identity: aws_credentials` entry**: sessions' calls use the identity that reads these secrets. Apply the [AWS limits](#limit-aws-permissions-for-session-calls), and keep [Secrets Manager and other risky hosts](#hosts-to-keep-out-of-a-cloud-identity-entry) out of that entry.
* **The network**: outbound 443 to the region's Secrets Manager endpoint, or a VPC endpoint for it.
* **Caching**: the proxy reuses each value for 5 minutes, so a rotated or revoked value can stay in use for up to 5 minutes.

### Google Cloud Secret Manager references

On Google Cloud, the Agent Proxy reads Secret Manager as its own Google Cloud identity, with these requirements and limits:

* **The `material` value**: `gcp-secretmanager:projects/<project>/secrets/<secret>/versions/<version>`, where the version is a number or an alias such as `latest`. The proxy doesn't start when this value omits the version.
* **The identity**: on a VM, the attached service account, unless a [credential file](#google-cloud-identity-for-the-agent-proxy) names another. In Kubernetes, [set up Workload Identity](#google-cloud-identity-for-the-agent-proxy) so that the proxy reads secrets as its Kubernetes service account's identity. Grant the identity the Secret Manager Secret Accessor role on those secrets alone, and give the VM the `cloud-platform` scope. Any process on the VM can use that identity, so for `gcp-secretmanager:` material, grant it nothing else.
* **Workload Identity**: in Kubernetes, check that nothing else can run as that namespace and service account in any cluster sharing that workload identity pool.
* **With an `identity: gcp_access_token` entry**: sessions' calls use the identity that reads these secrets. Apply the [Google Cloud limits](#limit-google-cloud-roles-for-session-calls), and keep [Secret Manager and other risky hosts](#hosts-to-keep-out-of-a-cloud-identity-entry) out of that entry.
* **The network**: outbound 443 to `secretmanager.googleapis.com`, which works through Private Google Access.
* **Caching**: the proxy reuses each value for 5 minutes, so a new version behind `latest` takes effect, and a disabled one stops, within 5 minutes.

### Other secret managers through a root script

For a secret manager other than AWS Secrets Manager or Google Cloud Secret Manager, write a root script that copies each secret into a file. Name each file with `file:` in the secrets file.

The script must meet these requirements:

* **Access**: it signs in as the VM's own identity, which may read those secrets alone. Any process on the VM can use that identity, so grant it nothing else.
* **Files**: it writes each value to `/run/agent-proxy-secrets/<id>`, mode 600, owned by the proxy's account, in a directory of mode 755, `root:root`. It writes to a temporary file there, made under `umask 077`, then moves it into place. It doesn't log values.
* **Revoked secrets**: it keeps the last file on a failure that means "try again later", such as a timeout. On any other failure, such as a deleted or disabled secret, it removes the file, so a revoked secret stops being sent.
* **Service**: it's owned by root and runs from its own root service, at boot before the proxy starts and then on a timer. Don't run it from the proxy's unit. A rotated-out or revoked value can stay in use for up to one interval, and longer while fetches keep failing for a reason that means "try again later".

## Refuse secrets from your organization's settings

To refuse secrets saved in your organization's settings, set `SELF_HOSTED_AGENT_PROXY_ACCEPT_INLINE_SECRETS` to `false` in the proxy's environment. By default, the proxy accepts the secrets and tokens that Anthropic sends from credentials saved in your organization's settings. With `false`, the proxy tells Anthropic, and Anthropic then refuses each request through that proxy that needs one of these:

* A secret saved in your organization's settings
* A header value that a rule in a bundle adds
* A token for an OAuth sign-in
* A token made from a saved private key or service account key

The proxy itself also refuses any such value it's sent, but still gets the [Anthropic tokens it keeps](/docs/en/self-hosted-agent-proxy-deploy#how-runners-register-through-the-agent-proxy), the runner and session tokens that the Anthropic API accepts directly. Credentials that use a secret reference to the secrets file still work.

With the setting at `false`, Anthropic still stores what you save in your organization's settings. By default, [checks](/docs/en/self-hosted-agent-proxy-data#request-details-in-each-check) still carry the values your sessions' own requests hold, such as cookies, API keys in headers other than `Authorization`, and tokens in query strings.

## Cloud identity for the self-hosted Agent Proxy

You can give the [self-hosted Agent Proxy](/docs/en/self-hosted-agent-proxy) its own AWS or Google Cloud identity, and use that identity from entries in the proxy's [secrets file](#secrets-file-entries).

> [!WARNING]
>
> By default, sessions can make the calls that the proxy's cloud identity has permission for on the hosts that its secrets file entry lists, including writes and secret reads. Before you add the entry, apply the [AWS](#limit-aws-permissions-for-session-calls) or [Google Cloud](#limit-google-cloud-roles-for-session-calls) limits, including these:
>
> * **Roles**: don't grant Owner, Editor, or administrator-level roles or policies, or rights to manage IAM.
> * **Compute**: don't grant rights to change VMs, read disks, or deploy or run code in any account or project that hosts the proxy, a runner, or the [orchestrator](/docs/en/self-hosted-environments-configuration#on-demand-runners). The same limit applies in an account or project that has the proxy's cloud identity or secrets.
> * **Secrets**: grant read access to the secrets the proxy reads and no others, and keep [secret stores and other risky hosts](#hosts-to-keep-out-of-a-cloud-identity-entry) out of the entry.
> * **Blocks**: set the `SELF_HOSTED_AGENT_PROXY_BLOCK_DANGEROUS_CLOUD_CALLS` environment variable to `all`, or to a list of types if sessions need calls that `all` blocks. [These blocks](#block-dangerous-cloud-calls-from-the-proxy%E2%80%99s-identity) are off by default and best effort, so rely on the identity's permissions as the limit.

## The proxy's own AWS identity

On AWS, to have the Agent Proxy sign sessions' requests as its AWS identity, set `identity: aws_credentials` in a secrets file entry, in place of its `material` field. When a credential saved in your organization's settings uses the proxy's AWS identity, the proxy then signs the request as that identity.

The proxy signs only for that entry's `allowed_hosts`, which must be exact hosts, and the secrets file may contain only one such entry. In Kubernetes, [give the proxy's pod its own IAM role](#where-the-agent-proxy-finds-its-aws-identity) before you add this entry.

### Save a credential for the AWS identity entry

Restart the proxy after you add or change the entry. Then add a new custom connector to a bundle, as in the [example steps](#set-up-an-example-secret-reference) and under [the same conditions](#when-the-form-offers-secret-references). Fill in these fields, then click **Connect**:

* **Credential type**: **AWS attached IAM role**, in the list's **Self-hosted agent proxy** group
* **Allowed websites**: the entry's hosts

### Where the Agent Proxy finds its AWS identity

The Agent Proxy needs an AWS identity for [`aws-secretsmanager:` material](#aws-secrets-manager-references) or an `identity: aws_credentials` entry, and finds it as the AWS SDK does. Its sources include EKS Pod Identity, an IAM role for its service account, an ECS task role, the EC2 instance profile, or `AWS_*` environment variables set for it. Don't give the proxy's account a person's sign-in or a person's access keys.

The proxy refuses a profile that uses IAM Identity Center, `aws login`, or `credential_process`. In Kubernetes, give the proxy's pod its own IAM role through EKS Pod Identity or IAM roles for service accounts (IRSA). If the pod has no role or other AWS credentials of its own and can reach instance metadata, the proxy uses the node's role.

### Limit AWS permissions for session calls

For sessions' calls, grant the proxy's AWS identity only what the calls need, within these limits:

* **Compute**: don't grant the rights ruled out in [Protect the Agent Proxy VM and its disk](/docs/en/self-hosted-agent-proxy-setup#protect-the-agent-proxy-vm-and-its-disk). Don't let it manage VMs or deploy or run code in any account that has the proxy, its identity, its secrets, a runner, or the [orchestrator](/docs/en/self-hosted-environments-configuration#on-demand-runners).
* **Policies and roles**: don't grant administrator-level policies, such as `AdministratorAccess`, or CloudFormation actions. Don't grant `iam:PassRole` on the proxy's role, the orchestrator's role, or any role that can read the proxy's secrets or a proxy, runner, or orchestrator disk. Don't let it assume any of these roles or change code that runs under them.
* **Sharing**: don't let it set resource policies or object ACLs, share resources, export data, or change or bypass S3 Object Lock retention and legal hold settings.
* **Data**: list each bucket's own S3 host in the entry, grant S3 access per bucket and prefix, and keep S3 Block Public Access on. A [Claude Tag bundle](https://claude.com/docs/claude-tag/concepts/glossary#bundle)'s [path limits](/docs/en/self-hosted-agent-proxy-setup#hosts-that-sessions-reach-through-the-agent-proxy) don't check the object that a copy reads or the objects that a batch delete removes. To refuse S3 copies and batch deletes, turn on the [`storage` type of block](#types-of-cloud-call-the-agent-proxy-can-block).

Read-only policies for Amazon ECR, AWS CodeArtifact, and Amazon S3 can include calls that return a token. Such a token works outside the proxy until it expires, for up to 12 hours. Omit those calls from the identity's policy unless sessions need them. The [`credentials` type of block](#types-of-cloud-call-the-agent-proxy-can-block) covers the ECR, CodeArtifact, S3 Access Grants, and S3 Express token calls.

## Google Cloud identity for the Agent Proxy

The Agent Proxy needs a Google Cloud identity when your secrets file [reads Google Cloud Secret Manager](#google-cloud-secret-manager-references) or [adds Google Cloud tokens](#google-cloud-tokens-from-the-proxy%E2%80%99s-identity) to sessions' requests. Otherwise, skip this section.

Give the proxy a service account, not a person's sign-in. It finds the account as Google Cloud's Application Default Credentials do:

* **On a Google Cloud VM or in GKE**: unless the `GOOGLE_APPLICATION_CREDENTIALS` environment variable is set, the proxy uses the VM's attached service account, or the Kubernetes service account's identity with Workload Identity. It gets either one from the metadata server. In GKE, set up Workload Identity for the proxy's Kubernetes service account, because without it the proxy can use the node's service account.
* **From a credential file**: set the `GOOGLE_APPLICATION_CREDENTIALS` environment variable to the file's path, such as on a machine outside Google Cloud. The proxy starts even with a bad file, so send a test request.
* **Network**: the proxy reaches the metadata server over plain HTTP. Over HTTPS, it reaches `secretmanager.googleapis.com` and the token hosts that its credential file names, such as `oauth2.googleapis.com`, `sts.googleapis.com`, and `iamcredentials.googleapis.com`. These calls work through Private Google Access.

A credential file can be a service account key, Workload Identity Federation, or service account impersonation whose source is one of the other two. For federation, the token must come from a file or from a URL on a loopback or link-local IP address. The proxy refuses AWS, executable, and certificate sources.

ID tokens with federation need `service_account_impersonation_url` in the file. For impersonation, or for ID tokens with federation, the source credentials or federated principal need the Service Account Token Creator role on the service account.

## Google Cloud tokens from the proxy's identity

To add Google Cloud tokens to sessions' requests, set `identity: gcp_access_token` or `identity: gcp_id_token` in a secrets file entry, in place of its `material` field.

With such an entry, the Agent Proxy creates a token as its own Google Cloud identity, and adds it to requests to the entry's hosts. The secrets file may contain only one entry of each kind.

This example has one entry of each kind:

```yaml theme={null}
gcp-access:
  identity: gcp_access_token
  allowed_hosts: [storage.googleapis.com, bigquery.googleapis.com]
  scopes: [https://www.googleapis.com/auth/cloud-platform]
gcp-id:
  identity: gcp_id_token
  allowed_hosts: [example.com]
```

In a `gcp_access_token` entry, the `scopes` field limits the scopes that a request may ask for. To limit what a token can do, rely on the [identity's roles](#limit-google-cloud-roles-for-session-calls), not on `scopes`. In a `gcp_id_token` entry, the `audiences` field can name, for each allowed host, the only audiences that a token for that host may be for. With none listed, the audience must be the host's own URL.

Limit each entry's hosts by its type:

* **`gcp_access_token`**: list only Google's API hosts, because the proxy refuses calls to other hosts. A Private Service Connect endpoint under a DNS name of your own isn't a Google API host.
* **`gcp_id_token`**: keep Google's API hosts out of `allowed_hosts`, because most blocks for dangerous cloud calls don't cover that entry.

### Save a credential for a Google Cloud token entry

Restart the proxy after you add or change the entry. Then add a new custom connector to a bundle, as in the [example steps](#set-up-an-example-secret-reference) and under [the same conditions](#when-the-form-offers-secret-references). Enter the entry's hosts in the **Allowed websites** field.

Set **Credential type** to the type for the entry's `identity` value, in the list's **Self-hosted agent proxy** group. Fill in that type's field, then click **Connect**:

* **`gcp_access_token`**: choose **GCP workload identity access token**. If the entry lists `scopes`, enter only scopes from that list in **OAuth scopes (optional)**. Leave the field empty only if the entry allows the default scope, `https://www.googleapis.com/auth/cloud-platform`.
* **`gcp_id_token`**: choose **GCP workload identity IAP**. Enter the audience that your service expects in **Audience**, or leave the field empty to use the first host's URL. Every host gets this audience. In the entry's `audiences` field, list it for each host whose URL differs from the audience or that already has audiences listed.

### Limit Google Cloud roles for session calls

For sessions' calls, grant the proxy's Google Cloud identity only what the calls need, within these limits:

* **Identities**: don't let it run code or commands as itself, as the [orchestrator](/docs/en/self-hosted-environments-configuration#on-demand-runners), or as any identity with access to the proxy's secrets or a proxy, runner, or orchestrator disk. Don't let it impersonate those identities.
* **Projects**: don't let it deploy code in a project that has the proxy, its service account, its secrets, a runner, or the orchestrator. For model calls in any project, use a custom role with `aiplatform.endpoints.predict`, because `roles/aiplatform.user` can also run training jobs.
* **Roles**: don't grant it Service Account User or Service Account Token Creator on itself, the orchestrator's service account, or their project, folder, or organization. Don't grant Owner, Editor, or any role that grants roles or creates service account keys. Leave in place the Token Creator grant that a [credential file](#google-cloud-identity-for-the-agent-proxy)'s federation or impersonation needs. Don't let sessions use the federated principal or source credentials that have that grant.
* **Data**: grant access per bucket or dataset, without admin roles. To let sessions run BigQuery queries, also grant BigQuery Job User on a project. Turn on uniform bucket-level access and public access prevention for buckets that sessions can write to.

A [bundle's method and path limits](/docs/en/self-hosted-agent-proxy-setup#hosts-that-sessions-reach-through-the-agent-proxy) check only what a request shows, so a batch or copy request can act on other objects the identity can reach. To refuse batch requests, turn on at least one [type of block](#types-of-cloud-call-the-agent-proxy-can-block). The `storage` type also covers some Cloud Storage copies.

Don't grant the proxy's Google Cloud identity the rights ruled out in [Protect the Agent Proxy VM and its disk](/docs/en/self-hosted-agent-proxy-setup#protect-the-agent-proxy-vm-and-its-disk), such as reading disks. Check roles at each level, from each VM's disk and service account up to the organization. Check read-only roles too, because some include read access to disks.

## Block dangerous cloud calls from the proxy's identity

To add best-effort blocks on sessions' calls that can expose secrets, cloud credentials, or the proxy's machine, set the `SELF_HOSTED_AGENT_PROXY_BLOCK_DANGEROUS_CLOUD_CALLS` environment variable. The variable applies to calls that use an `identity: aws_credentials` or `identity: gcp_access_token` entry, and in part to a `gcp_id_token` entry. By default it's empty and blocks none of these calls.

If you set `all` or list the [`storage` type](#types-of-cloud-call-the-agent-proxy-can-block), S3 and Cloud Storage copies made with another credential, such as a saved key, can also fail. No other type applies to those credentials, so limit them with their own permissions. The blocks are best effort, so rely on the identity's [AWS permissions](#limit-aws-permissions-for-session-calls) or [Google Cloud roles](#limit-google-cloud-roles-for-session-calls) as the limit, and check the [hosts to keep out of the entry](#hosts-to-keep-out-of-a-cloud-identity-entry).

The value to set depends on what sessions do with the identity:

* **S3 reads, Google Cloud `GET` reads, and BigQuery queries only**: set `all`, which blocks every [type of call](#types-of-cloud-call-the-agent-proxy-can-block). Sessions' calls as the AWS identity are then limited to S3 reads on a bucket's own host. With a `gcp_access_token` entry, only BigQuery queries and jobs, and `GET` and `HEAD` reads that no type blocks, go through.
* **Other calls**: list only the [types](#types-of-cloud-call-the-agent-proxy-can-block) whose calls sessions don't need. Omit `read-only` if sessions write, call other AWS services, or send Google Cloud calls as `POST`, such as predictions on Google Cloud's Agent Platform. To block the other four types, set `secrets,credentials,compute,storage`.

To turn on the blocks, [set the variable and restart the proxy](/docs/en/self-hosted-agent-proxy-reference#run-the-agent-proxy-as-a-service). Then check that the proxy's log has an `agent_proxy_dangerous_cloud_calls_blocked` line with the value you set. If the line is missing, the blocks are off, so [update the proxy](/docs/en/self-hosted-agent-proxy-troubleshooting#update-the-agent-proxy-or-replace-its-key).

### Types of cloud call the Agent Proxy can block

To block some types of cloud call, set the `SELF_HOSTED_AGENT_PROXY_BLOCK_DANGEROUS_CLOUD_CALLS` environment variable to a comma-separated list, such as `secrets,credentials`. If the list has an unknown value, the proxy doesn't start. Use `all` where you can, because a call of one type can lead to access that another type blocks.

Anthropic's [check of each request](/docs/en/self-hosted-agent-proxy-data#request-details-in-each-check) applies the blocks, so calls can start failing while the proxy's version stays the same. This happens if Anthropic adds calls to a type that you block, or adds a type while you use `all`. To keep a fixed set of types, list them by name.

This table gives examples of the services and calls each type blocks:

| Type | AWS | Google Cloud |
| :- | :- | :- |
| `secrets` | Secrets Manager, the Systems Manager API, and KMS | Secret Manager, Parameter Manager, and Cloud KMS |
| `credentials` | STS, IAM, and some calls that return another service's token | STS, IAM, API keys, `setIamPolicy` calls, and services such as Cloud Build and GKE |
| `compute` | EC2 and EBS | Compute Engine calls that write, or that read a VM's serial console output or screenshots |
| `storage` | S3 copies and batch deletes | Some Cloud Storage copies |
| `read-only` | Every call except S3 `GetObject`, `HeadObject`, `HeadBucket`, `ListObjects`, `ListObjectsV2`, and `GetBucketLocation` on a bucket's or access point's own host | Every call except `GET` and `HEAD` reads and BigQuery queries and jobs |

With any type listed, some calls that reach these services indirectly fail too, such as AWS CloudFormation calls, Google Cloud batch requests, and form bodies sent to Google APIs.

On Google Cloud, the `read-only` type has these limits:

* **Secret and credential reads**: on its own, it allows `GET` calls that other types block, such as Secret Manager reads. List it with the other types, or set `all`.
* **BigQuery**: queries and jobs can still write or export data, with `all` too. Grant the identity no BigQuery roles beyond BigQuery Data Viewer and BigQuery Job User. Those roles still allow exports. A job can also write to any dataset or bucket that grants the identity write access. Use [VPC Service Controls](https://docs.cloud.google.com/bigquery/docs/vpc-sc) to limit where data can go.

### Hosts to keep out of a cloud identity entry

Calls that use an `aws_credentials` or `gcp_access_token` entry run as the proxy's cloud identity, so sessions could read its cloud secrets or get cloud credentials that work outside the proxy.

> [!WARNING]
>
> Whether or not you set the `SELF_HOSTED_AGENT_PROXY_BLOCK_DANGEROUS_CLOUD_CALLS` environment variable, keep these kinds of host out of that entry's `allowed_hosts`:
>
> * **Secret and key stores**: such as AWS Secrets Manager, AWS Systems Manager, AWS KMS, Google Cloud Secret Manager, Parameter Manager, and Cloud KMS
> * **Identity services**: such as STS and IAM
> * **AWS CloudFormation**
> * **Services that run commands as the caller**: such as `cloudcli.googleapis.com` and `geminicloudassist.googleapis.com`
> * **Shared hosts**: such as `www.googleapis.com`, which serves several Google APIs
>
> Apply the [AWS](#limit-aws-permissions-for-session-calls) or [Google Cloud](#limit-google-cloud-roles-for-session-calls) limits before you list services that manage VMs or deploy or run code, such as EC2, Lambda, ECS, and Compute Engine. Don't let the identity manage VMs or deploy or run code in any account or project that has the proxy, its identity, its secrets, a runner, or the [orchestrator](/docs/en/self-hosted-environments-configuration#on-demand-runners).
>
> Without the `read-only` type, some of these calls stay unblocked, such as Lambda calls and most ECS calls. Even with `all`, most Compute Engine `GET` reads stay unblocked.

## Next steps

* [Hooks and redaction](/docs/en/self-hosted-agent-proxy-hooks): request hooks, redacting header and query values, and stripping headers
* [What the self-hosted Agent Proxy sends to Anthropic](/docs/en/self-hosted-agent-proxy-data): data flow, request checks, API calls, and GitHub traffic
* [Agent Proxy reference](/docs/en/self-hosted-agent-proxy-reference): settings, exit statuses, files, ports, and refused address ranges