# What the self-hosted Agent Proxy sends to Anthropic
Source: https://code.claude.com/docs/en/self-hosted-agent-proxy-data

See what a self-hosted Agent Proxy sends to Anthropic: request checks, API calls, and relayed GitHub traffic, and how to keep values out.

The [self-hosted Agent Proxy](/docs/en/self-hosted-agent-proxy) runs in your network, but some data from your sessions' requests reaches Anthropic, including:

* **API calls**: model calls, claude.ai connector calls, token redemption, and the session's transcript of what Claude reads and writes
* **Checks**: descriptions of requests, which the proxy sends before it forwards them. One check can cover a session's connections to the Anthropic API.
* **Relayed GitHub traffic**: in sessions that use [Anthropic-managed git](#github-traffic-the-proxy-relays)

For the records Anthropic can keep, see [What Anthropic keeps from Agent Proxy traffic](#what-anthropic-keeps-from-agent-proxy-traffic).

## Data flow through the self-hosted Agent Proxy

Anthropic tokens are the runner and session tokens that the Anthropic API accepts directly. For what each part, token, and secret is, see [Secrets and data in each part of a proxy setup](#secrets-and-data-in-each-part-of-a-proxy-setup).

This diagram shows the traffic that goes through the proxy, and what each path carries:

![Diagram of data flow between a runner and its session, the self-hosted Agent Proxy, Anthropic, GitHub, and other services and hosts. Arrows A through H are described in the table that follows.](https://mintcdn.com/claude-code/YB7cfQ3GGHWloF2k/images/self-hosted-agent-proxy-data-flow.svg?fit=max\&auto=format\&n=YB7cfQ3GGHWloF2k\&q=85\&s=8f44c60a6566151482455c55e4f2ce11)

The following table lists each arrow in the diagram, with its path and what it carries:

| Arrow | Path | What it carries |
| :- | :- | :- |
| A | Runner and session to the proxy | The session's requests, Anthropic API calls included, and HTTPS clones by a runner without Anthropic-managed git. By default, also the runner's registration and polling. |
| B | Proxy to Anthropic | [Checks](#request-details-in-each-check): details such as method, host, and path. By default, also query string and header values, including cookies and API keys in headers other than `Authorization`, whose value they omit. They carry the session's credential. When that credential [works only through the proxy](/docs/en/self-hosted-agent-proxy-deploy#how-runners-register-through-the-agent-proxy), they carry the Anthropic token that the proxy keeps for it instead. Today, checks don't include request or response bodies. |
| C | Anthropic to the proxy | Anthropic's answer to each check, which can carry [secrets and tokens](#credentials-with-a-self-hosted-agent-proxy) from credentials saved in your organization's settings |
| D | Proxy to Anthropic | [API calls](#api-calls-through-the-agent-proxy), including model calls, [claude.ai connector calls](/docs/en/self-hosted-environments-deploy#connector-traffic-leaves-your-network), and the session's transcript. The proxy decrypts them and redeems the session's token for its Anthropic token on some API routes, model calls included. For a session whose tokens also work without the proxy, such as on a runner that [registers directly](/docs/en/self-hosted-agent-proxy-deploy#register-a-runner-directly-with-anthropic), the proxy can pass the connection through without decrypting it. |
| E | Proxy to Anthropic | [Token redemption](#api-calls-through-the-agent-proxy), which can carry the request's unredacted path, without its query string. When a runner registers, it carries the [secret that the runner starts with](#secrets-and-data-in-each-part-of-a-proxy-setup). |
| F | Proxy to Anthropic | [The proxy's own calls](#calls-the-agent-proxy-makes-for-itself) for tokens with its key, heartbeats, and the certificate authority (CA) certificate for the GitHub relay, and Claude Code's download of the proxy |
| G | Proxy to Anthropic, then GitHub | [Relayed GitHub traffic](#github-traffic-the-proxy-relays), sent whole, with its headers, cookies, query string, and body, less the headers the proxy removes. Anthropic also receives GitHub's response. |
| H | Proxy to services and hosts, in your network or outside it | Allowed requests, forwarded from your network. Today, bodies pass directly between the proxy and the host, except in relayed GitHub traffic. When the host is Anthropic's, the request reaches Anthropic or [the provider that serves the site](#request-details-in-each-check), body included. |

The proxy doesn't send these credentials to Anthropic unless a service repeats one, or a [call that uses its cloud identity](/docs/en/self-hosted-agent-proxy-credentials#hosts-to-keep-out-of-a-cloud-identity-entry) returns one, in a response to the session:

* The credentials of the proxy's own cloud identity
* A secret from the [secrets file](/docs/en/self-hosted-agent-proxy-credentials#secrets-file-entries), or a Google Cloud ID token the proxy creates, when the entry's `allowed_hosts` includes no Anthropic host

What the session reads can reach Anthropic, such as in its [transcript](#api-calls-through-the-agent-proxy). For traffic that doesn't go through the proxy, see [Runner traffic that skips the Agent Proxy](/docs/en/self-hosted-agent-proxy-deploy#runner-traffic-that-skips-the-agent-proxy) and [Paths a session keeps around the Agent Proxy](/docs/en/self-hosted-agent-proxy-deploy#paths-a-session-keeps-around-the-agent-proxy).

### Secrets and data in each part of a proxy setup

The orchestrator, runner, session, Agent Proxy, and Anthropic each hold different secrets and data:

* **[Orchestrator](/docs/en/self-hosted-environments-configuration#on-demand-runners)**: optional, and recommended. It has your [environment secret](/docs/en/self-hosted-environments#key-concepts), the credential that registers runners. It starts a runner for each session that's queued with no runner available. When each runner starts on a different host from the orchestrator, the secret stays off the runners.
* **Runner**: a pod, VM, or container that registers with Anthropic, takes a session, and checks out its repository. It has the secret it starts with. That's the environment secret, or for an on-demand runner the single-use secret that its [`spawn-runner` hook](/docs/en/self-hosted-environments-configuration#the-spawn-runner-hook) receives.
  * **Tokens**: by default, the runner and its sessions hold [tokens that work only through an Agent Proxy](/docs/en/self-hosted-agent-proxy-deploy#how-runners-register-through-the-agent-proxy) for their environment. [Some tokens also work without the proxy](/docs/en/self-hosted-agent-proxy-deploy#paths-a-session-keeps-around-the-agent-proxy).
* **Session**: the Claude Code process that does the work. It runs as the runner's user, and the proxy adds your services' credentials to its requests.
* **Agent Proxy**: has the Agent Proxy key, which identifies the proxy to Anthropic, and any secrets you keep on its machine. It also has the key of its interception CA, which lets it decrypt sessions' requests. Sessions get only that CA's certificate. The proxy keeps the Anthropic tokens for runners and sessions in memory, and sees the secret that a runner starts with.
* **Anthropic**: has the session's queue and transcript, answers the proxy's checks, and stores the credentials you save in your organization's settings.

## Request details in each check

When a session sends a request over HTTP or HTTPS, the proxy sends Anthropic a check that describes the request before it forwards anything. The proxy decrypts HTTPS connections, on any port. Connections to the Anthropic API [can work differently](#api-calls-through-the-agent-proxy).

A check on one request includes these parts:

* **Request details**: the request's method, scheme, host, port, path, and content length, among other details. The check also carries a random request ID and the features the proxy supports.
* **Query string and header values**: by default, the check carries the whole query string and every header the proxy doesn't remove, with its value, including cookies and API keys in headers other than `Authorization`.
* **Names of removed headers**: for the session's `Authorization` header and the headers you [strip](/docs/en/self-hosted-agent-proxy-hooks#redact-or-strip-header-and-query-values), Anthropic gets only the names.
* **The session's credential**: the session sends the proxy a credential that Anthropic issued to it, as `Proxy-Authorization`. The proxy removes that header and sends the credential to Anthropic in a separate field of each check. When the credential works only through the proxy, that field carries the Anthropic token that the proxy keeps for it.

Today, checks don't include request or response bodies. Today, bodies pass directly between the proxy and the host, except in [GitHub traffic the proxy relays](#github-traffic-the-proxy-relays) to Anthropic. When the host is Anthropic's, such as one [allowed by default](/docs/en/self-hosted-agent-proxy-reference#anthropic-hosts-allowed-by-default), the request reaches Anthropic or the provider that serves the site, body included. For example, a third-party provider serves `code.claude.com/docs` and `claude.com/docs`.

### Where a session's Authorization header goes

The proxy forwards a session's own `Authorization` header only to the request's own host.

A program in a session can send a sign-in it can read, such as a `.netrc` entry or a command-line tool's token, to an allowed HTTPS host. When no saved credential is added for that host, the proxy forwards the sign-in.

The proxy removes the header in these cases:

* On requests to `anthropic.com`, `claude.ai`, `claude.com`, and their subdomains other than `api.anthropic.com`, to github.com and its subdomains, and to the hosts GitHub uses for user content and its container registry
* On plain HTTP
* By default, on requests the proxy adds a saved credential to
* On every request the proxy decrypts, if you [strip](/docs/en/self-hosted-agent-proxy-hooks#redact-or-strip-header-and-query-values) `Authorization`. A saved credential that sets `Authorization` is still added. If you strip `Authorization`, runners need to [register directly](/docs/en/self-hosted-agent-proxy-deploy#register-a-runner-directly-with-anthropic).

## API calls through the Agent Proxy

What Claude reads and writes in a session reaches Anthropic, such as in the session's transcript, with or without the Agent Proxy. Connections to the Anthropic API skip some of the steps in [Path of a session's request through the Agent Proxy](/docs/en/self-hosted-agent-proxy#path-of-a-session%E2%80%99s-request-through-the-agent-proxy):

* **Decryption of API connections**: the proxy decrypts the connection and can forward requests without a separate check. It redeems the token a runner or session sends for the Anthropic token on some API routes, model calls included. The decrypted traffic includes model calls, [claude.ai connector calls](/docs/en/self-hosted-environments-deploy#connector-traffic-leaves-your-network), and the session's transcript.
* **Tokens that also work without the proxy**: for a session whose tokens also work without the proxy, such as on a runner that [registers directly](/docs/en/self-hosted-agent-proxy-deploy#register-a-runner-directly-with-anthropic), the proxy checks each API connection. It can then pass that connection through without decrypting it.
* **Checks on API connections**: one check can cover a session's connections, and that check doesn't include headers. To redeem a token, the proxy can also send the request's unredacted path, without its query string. When a runner registers, these calls carry the secret it starts with to Anthropic to check it.

### Calls the Agent Proxy makes for itself

The proxy calls the Anthropic API for itself to do these tasks:

* Get short-lived tokens with its key
* Redeem runners' and sessions' credentials for Anthropic tokens
* Send a heartbeat about every 30 seconds with details such as a random ID and its version
* Fetch the CA certificate for the GitHub relay

The running proxy sends no telemetry and calls no other Anthropic address for itself.

Separately, on a VM and in Kubernetes, the proxy's own Claude Code downloads the proxy's binary from the Anthropic API. On a VM, that Claude Code is installed and updated from `claude.ai` and `downloads.claude.ai`. The proxy's [`doctor` command](/docs/en/self-hosted-agent-proxy-troubleshooting#health-checks-for-the-agent-proxy) also checks that it can reach `downloads.claude.ai`.

## GitHub traffic the proxy relays

[Anthropic-managed git](/docs/en/self-hosted-environments-deploy#use-the-anthropic-git-proxy) is the git access that claude.ai sets up for a session, on runners started with `--use-anthropic-git-proxy` or `CLAUDE_RUNNER_USE_GIT_PROXY=1`. In a session that uses Anthropic-managed git, the proxy relays the session's GitHub traffic to Anthropic, and Anthropic makes each request with the session's Anthropic-managed git access. This works for `git`, `gh`, and any other program in the session that trusts the proxy's interception CA.

The relay covers these hosts, and Anthropic receives these parts of each request:

* **Relayed hosts**: the proxy decrypts the session's requests to github.com, which serves git, and to GitHub's API, upload, and archive hosts. These can include requests to a GitHub Enterprise host your organization has registered with Claude, even in a session whose repositories are [all on github.com](/docs/en/self-hosted-environments-deploy#use-the-anthropic-git-proxy). The proxy sends each of those requests to Anthropic whole, and Anthropic makes the request as the session's GitHub identity.
* **What Anthropic receives**: Anthropic receives each relayed request with its cookies, the tokens in its query string, and its body, and also GitHub's response.
* **What the proxy removes**: the proxy removes `Authorization`, `Proxy-Authorization`, and the headers you [strip](/docs/en/self-hosted-agent-proxy-hooks#redact-or-strip-header-and-query-values), so a token that a tool sends to GitHub in `Authorization` isn't used. A token that a tool puts in a relayed request's query string or body reaches Anthropic.

## Limit what Anthropic receives from the Agent Proxy

To limit what Anthropic receives, redact or strip values, use a request hook, or keep secrets on the proxy's side:

* **Header and query values**: to keep a header value out of the check, [redact or strip it](/docs/en/self-hosted-agent-proxy-hooks#redact-or-strip-header-and-query-values). You can also redact query values, on a [best-effort basis](/docs/en/self-hosted-agent-proxy-hooks#limits-of-query-redaction). Redaction doesn't apply to request paths or to the [GitHub traffic the proxy relays](#github-traffic-the-proxy-relays).
  * **Forwarded requests**: redaction doesn't change the values in a request the proxy forwards. In a request to one of Anthropic's own hosts, the real values of what you redact still reach Anthropic or [the provider that serves the site](#request-details-in-each-check).
  * **[Claude Tag bundle](https://claude.com/docs/claude-tag/concepts/glossary#bundle) rules**: a rule that blocks requests by comparing a redacted value [stops matching](/docs/en/self-hosted-agent-proxy-hooks#effect-of-redaction-on-bundle-rules).
* **Whole requests**: to keep the proxy from sending a request to Anthropic, use a [request hook](/docs/en/self-hosted-agent-proxy-hooks#request-hooks), which runs for hosts other than `api.anthropic.com`. A request that the hook blocks or answers itself isn't sent to Anthropic, but what the hook returns can appear in the session's transcript. What Claude writes in the session, such as the command that made the request, still reaches Anthropic.
* **Secrets**: to keep a secret on the proxy's side, [use a secret reference](/docs/en/self-hosted-agent-proxy-credentials#use-a-secret-reference). You can also [refuse secrets from your organization's settings](/docs/en/self-hosted-agent-proxy-credentials#refuse-secrets-from-your-organization%E2%80%99s-settings). With that setting, Anthropic still stores what you save in your organization's settings.

## Credentials with a self-hosted Agent Proxy

The proxy can add a credential from its secrets file, from its own cloud identity, or from credentials saved in your organization's settings. A secret from the secrets file, or a Google Cloud ID token the proxy creates, isn't sent to Anthropic, except in these cases:

* The entry's `allowed_hosts` includes an Anthropic host.
* A service repeats it in a response to the session.
* A [call that uses the proxy's cloud identity](/docs/en/self-hosted-agent-proxy-credentials#hosts-to-keep-out-of-a-cloud-identity-entry) returns it to the session.

What the session reads can reach Anthropic, such as in its [transcript](#api-calls-through-the-agent-proxy).

Review where each source keeps its secret, and what the proxy gets from it:

* **The proxy's secrets file**: a YAML file on the proxy's machine. Each entry names the hosts that the secret may go to. It also names where the proxy reads the secret, such as a file, an environment variable, AWS Secrets Manager, or Google Cloud Secret Manager. The proxy reads the secret itself. See [the setup steps](/docs/en/self-hosted-agent-proxy-credentials#use-a-secret-reference) and [value sources](/docs/en/self-hosted-agent-proxy-credentials#value-sources-for-a-secrets-file-entry).
* **The proxy's own cloud identity**: on AWS or Google Cloud, the proxy can sign requests or get tokens as the identity of the machine or pod it runs on. For when that identity's credentials can reach Anthropic, see [Data flow through the self-hosted Agent Proxy](#data-flow-through-the-self-hosted-agent-proxy).
  * **Permissions**: when the proxy signs a request with its [AWS identity](/docs/en/self-hosted-agent-proxy-credentials#the-proxy%E2%80%99s-own-aws-identity) or adds a token from its Google Cloud identity, the request gets that identity's permissions. Give the identity only the access that your sessions need.
* **Your organization's settings**: credentials you save in a bundle in [**Organization settings > Claude Tag**](https://claude.ai/admin-settings/claude-tag). Anthropic stores them. A static secret, such as a bearer token, a password, or an AWS secret access key, goes to the proxy when a request needs it.
  * **Tokens from Anthropic**: for a private key or a Google Cloud service account key saved in your organization's settings, the proxy gets only a token made from it, whose lifetime the provider sets. The key stays with Anthropic.
  * **OAuth sign-ins**: for a service your organization signed in to with OAuth as a bundle credential, the proxy gets that service's access token.

## What Anthropic keeps from Agent Proxy traffic

For sessions in [Claude Tag](https://claude.com/docs/claude-tag/overview) and the sessions and [Claude Tag routines](https://claude.com/docs/claude-tag/users/proactivity#manage-standing-work) they start, Anthropic can keep [network events](https://claude.com/docs/claude-tag/concepts/data-lifecycle#network-events-from-a-self-hosted-agent-proxy) for requests through the proxy, on a [best-effort basis](https://claude.com/docs/claude-tag/admins/audit#what-the-network-events-export-can-miss). For [GitHub traffic that the proxy relays](#github-traffic-the-proxy-relays) to Anthropic, an event includes up to the first 4 KB of the request body and of the response body. See also [usage records](https://claude.com/docs/claude-tag/concepts/data-lifecycle#usage-records-for-a-self-hosted-agent-proxy) for requests that use a saved credential.

For logs, keys, and other records in all sessions, see [Other records Anthropic keeps for a self-hosted Agent Proxy](https://claude.com/docs/claude-tag/concepts/data-lifecycle#other-records-anthropic-keeps-for-a-self-hosted-agent-proxy).

### Agent Proxy keys and network events in data exports

Your organization's data export can omit Agent Proxy key details and [network events](#what-anthropic-keeps-from-agent-proxy-traffic), including if your organization used the proxy earlier and now uses [customer-managed encryption keys](https://platform.claude.com/docs/en/manage-claude/cmek) (CMEK).

## Related resources

* [Self-hosted Agent Proxy](/docs/en/self-hosted-agent-proxy): how requests flow through the proxy, where credentials come from, and its main limits
* [Set up the self-hosted Agent Proxy](/docs/en/self-hosted-agent-proxy-setup): prerequisites, the setup steps, and pointing runners at the proxy
* [Agent Proxy reference](/docs/en/self-hosted-agent-proxy-reference): settings, exit statuses, files, ports, and refused address ranges
* [Network events from a self-hosted Agent Proxy](https://claude.com/docs/claude-tag/concepts/data-lifecycle#network-events-from-a-self-hosted-agent-proxy): what Anthropic can keep from requests through the proxy