# Deploy the self-hosted Agent Proxy to production
Source: https://code.claude.com/docs/en/self-hosted-agent-proxy-deploy

Check how runners register through the self-hosted Agent Proxy, plan for open paths and GitHub limits, and run the proxy in a Kubernetes pod.

Check how runners register through the [self-hosted Agent Proxy](/docs/en/self-hosted-agent-proxy), which paths stay open around it, and what works for git and GitHub. To run the proxy in Kubernetes, see [Run the Agent Proxy in a Kubernetes pod](#run-the-agent-proxy-in-a-kubernetes-pod).

## How runners register through the Agent Proxy

By default, a runner with the [proxy's address](/docs/en/self-hosted-agent-proxy-setup#runner-requirements-behind-the-agent-proxy) registers through the proxy. Behind the proxy, the runner and its sessions hold tokens that work only through an Agent Proxy for their environment. The proxy keeps their Anthropic tokens, the runner and session tokens that the Anthropic API accepts directly, in memory. It puts them on requests to some API routes, model calls included. [Some tokens also work without the proxy](#paths-a-session-keeps-around-the-agent-proxy).

### Outages for runners that register through the Agent Proxy

With the Agent Proxy down, a runner that registers through it can't start and its API calls fail. If the proxy stays down longer than that runner's [lease](/docs/en/self-hosted-environments#session-lifecycle), the runner [can be removed and then exits](/docs/en/self-hosted-environments-deploy#when-the-runner-exits), which interrupts the sessions running on it. A session that resumes on another runner [loses its unpushed work](/docs/en/self-hosted-environments-deploy#resumed-sessions-lose-unpushed-work).

### Register a runner directly with Anthropic

When you register a runner directly, its registration and its own calls to Anthropic skip the Agent Proxy. Its sessions still go through the proxy, with tokens that also work without it.

Keep runners registering through the proxy where you can. A runner that registers directly needs direct access to the Anthropic API, and while that access is open, sessions can [reach the Anthropic API without the proxy](#paths-a-session-keeps-around-the-agent-proxy). If you block GitHub hosts, also check the [limits of those blocks](#limits-of-blocking-github-hosts-at-the-agent-proxy).

Register a runner directly only when you need to, such as in these cases:

* You [strip the `Authorization` header](/docs/en/self-hosted-agent-proxy-hooks#redact-or-strip-header-and-query-values)
* The runner itself can't reach the proxy, or only a [wrapper script](/docs/en/self-hosted-environments-configuration#wrapper-scripts) trusts the proxy's [certificate authorities (CAs)](/docs/en/self-hosted-agent-proxy-setup#trust-the-cas-of-a-self-hosted-agent-proxy)
* A wrapper script, [lifecycle hook](/docs/en/self-hosted-environments-configuration#lifecycle-hooks), or service [verifies, decodes, or exchanges the session token](/docs/en/self-hosted-environments-identity), checks the token's format, or sends it to the Anthropic API directly
* Sessions start a runner of their own

To register runners directly, first reopen their [direct access to the Anthropic API](#runner-traffic-that-skips-the-agent-proxy). Then start them with the `--no-agent-proxy-session-tokens` flag, or set the `SELF_HOSTED_RUNNER_NO_AGENT_PROXY_SESSION_TOKENS` environment variable to `1`. With an [orchestrator](/docs/en/self-hosted-environments-configuration#on-demand-runners), set the flag on the orchestrator, and have your `spawn-runner` hook set the variable on each runner it starts.

> [!NOTE]
>
> If the runner itself can't reach the proxy or doesn't trust its [listener certificate](/docs/en/self-hosted-agent-proxy-setup#make-the-agent-proxy-cas-and-listener-certificate), first reopen direct API access. Then set [`SELF_HOSTED_RUNNER_SKIP_AGENT_PROXY_CHECK=1`](/docs/en/self-hosted-environments-reference#environment-variable-only-settings) on the runner in place of that flag or variable, and the runner registers directly. The runner and its sessions then hold tokens that also work without the proxy. Without `SELF_HOSTED_RUNNER_SKIP_AGENT_PROXY_CHECK`, each session fails the runner's [proxy check](/docs/en/self-hosted-agent-proxy-troubleshooting#runners-that-fail-to-reach-an-agent-proxy).

To switch a runner back to registering through the proxy, remove the flag or variable you set and replace the runner. Until it exits, the runner keeps its tokens that also work without the proxy. For when to close direct API access again, see [Apply the runner egress rule](/docs/en/self-hosted-agent-proxy-setup#apply-the-runner-egress-rule).

### Runner traffic that skips the Agent Proxy

When you apply the [runner egress rule](/docs/en/self-hosted-agent-proxy-setup#apply-the-runner-egress-rule), plan for the traffic from these sources that skips the Agent Proxy:

* **The orchestrator and its `spawn-runner` hook**: run them on a machine without sessions, or in Kubernetes in a namespace without runners, and outside what the egress rule selects. Give them direct access to the Anthropic API.
* **Runners that [register directly](#register-a-runner-directly-with-anthropic)**: also allow the Anthropic API's [inbound addresses](https://platform.claude.com/docs/en/api/ip-addresses#inbound-ip-addresses) on 443, with a hosts entry for `api.anthropic.com`. In Kubernetes, apply the [`claude-runner-direct-api` policy](/docs/en/self-hosted-agent-proxy-setup#apply-the-runner-egress-rule) and give those runners its `direct-api` label.
* **Lifecycle hooks' own network calls, SSH clones, and [pushes that the runner makes with your own git credentials](#git-and-github-limits-behind-a-self-hosted-agent-proxy)**: these run as the runner's user, so the egress rule blocks them. A host you open for them is open to sessions too.
  * **Git fetches from [Anthropic-managed git](#git-and-github-limits-behind-a-self-hosted-agent-proxy) at the Anthropic API**: unless the runner registers directly, these can go through the proxy.

### Errors on runners that register through the Agent Proxy

The following table shows the cause or fix for each message or failure on a runner behind the Agent Proxy:

| What you see | Cause or fix |
| :- | :- |
| `decode-token error: this is a proxy session token` | Expected, because the session's token works only through the proxy. If a wrapper script or lifecycle hook needs the claims, [register the runner directly](#register-a-runner-directly-with-anthropic), then start a new session. |
| A runner exits at start with `(HTTP 407)` in an error that names the Agent Proxy | Update every copy of the proxy. Check that the [secret that the runner starts with](/docs/en/self-hosted-agent-proxy-data#secrets-and-data-in-each-part-of-a-proxy-setup) is current, and that the [Agent Proxy key](/docs/en/self-hosted-agent-proxy-setup#issue-and-place-the-agent-proxy-key) is for the same environment. If it still fails, contact your Anthropic account team. Before you opt out as the error suggests, see [Register a runner directly with Anthropic](#register-a-runner-directly-with-anthropic). |
| A runner exits at start, and the proxy `refused the connection (HTTP 403)` | Check whether a device in front of the proxy refused the runner. If not, contact your Anthropic account team, because your organization's compliance settings may not allow the proxy. |
| A runner exits at start, and the proxy `refused the connection (HTTP 503)` | Check the causes listed for `proxy unavailable` in [Errors on requests through the Agent Proxy](/docs/en/self-hosted-agent-proxy-troubleshooting#errors-on-requests-through-the-agent-proxy). |
| A runner under the [egress rule](/docs/en/self-hosted-agent-proxy-setup#apply-the-runner-egress-rule) exits with `RegisterRunner failed: getaddrinfo EAI_AGAIN api.anthropic.com` | The runner is registering directly. Check that it gets the proxy's address. Then check for [an older `claude`](/docs/en/self-hosted-agent-proxy-setup#runner-requirements-behind-the-agent-proxy), including one that a wrapper script starts. [Update every copy of the proxy, then the runner's Claude Code](/docs/en/self-hosted-agent-proxy-troubleshooting#update-the-agent-proxy-or-replace-its-key). Last, check for [settings that make it register directly](#register-a-runner-directly-with-anthropic). Leave DNS closed and `HTTPS_PROXY` unset. |
| 403 `proxy refused: with no live session, this credential carries only its own calls` | Check whether the session has ended. If the runner sent the refused request and you strip the `Authorization` header, register the runner directly. |
| 401 from the Anthropic API in a program that a session started | One cause is a token the program read before the session's token refreshed. Have the session start the program again. |

## Paths a session keeps around the Agent Proxy

Plan for each of these paths, which the Agent Proxy doesn't close:

* **The Anthropic API**: a session can reach it directly wherever the [egress rule](/docs/en/self-hosted-agent-proxy-setup#apply-the-runner-egress-rule) allows it, such as on a runner that [registers directly](#register-a-runner-directly-with-anthropic). While that access is open, don't rely on the proxy to limit where sessions send data.
* **The runner's secret, environment, and files**: a session runs as the runner's user, so it can read the secret that the runner starts with. It may be able to read the runner's environment and any file that user can read. Some tokens on the runner also work without the proxy, including that secret and some of a session's tokens.
  * **What to do**: keep the egress rule in place, and [limit runner privileges, secrets, and host access](/docs/en/self-hosted-agent-proxy-setup#limit-runner-privileges-secrets-and-host-access).
* **DNS, the cloud metadata server, and a pod's own node**: block DNS and metadata for the account or pod that sessions run as. In Kubernetes, some network plugins still let a pod reach its own node, so [test these paths](/docs/en/self-hosted-agent-proxy-setup#check-the-egress-rule-from-a-throwaway-runner).

A lifecycle hook can run a credential helper or filter driver that a session named in git config, as [Git configuration inside lifecycle hooks](/docs/en/self-hosted-environments-configuration#git-configuration-inside-lifecycle-hooks) describes. Treat any credential your hook gives git as one a session can obtain.

### Limits of blocking GitHub hosts at the Agent Proxy

If you block GitHub hosts with [Claude Tag bundle](https://claude.com/docs/claude-tag/concepts/glossary#bundle) rules or a [request hook](/docs/en/self-hosted-agent-proxy-hooks#request-hooks), sessions can keep some GitHub access through Anthropic. On a runner that uses [Anthropic-managed git](/docs/en/self-hosted-agent-proxy-data#github-traffic-the-proxy-relays) or [registers directly](#register-a-runner-directly-with-anthropic), more of that access can stay open, such as calls to the built-in GitHub tools, whose names start with `mcp__github__`.

To limit sessions' GitHub access through Anthropic, keep every runner in the environment [registering through the proxy](#how-runners-register-through-the-agent-proxy) without Anthropic-managed git. On those runners, Claude's calls to the built-in GitHub tools fail unless they start or stop [watching a pull request](/docs/en/claude-code-on-the-web#auto-fix-pull-requests).

## Git and GitHub limits behind a self-hosted Agent Proxy

Through the Agent Proxy, git over SSH and GitHub's GraphQL API don't work, and other git and GitHub access needs setup:

* **Anthropic-managed git**: the git access that claude.ai sets up for a session works for github.com on runners that meet the requirements in [Use the Anthropic git proxy](/docs/en/self-hosted-environments-deploy#use-the-anthropic-git-proxy). If you block GitHub hosts, check the [limits of those blocks](#limits-of-blocking-github-hosts-at-the-agent-proxy) first.
* **Pushes from the runner**: a push to your git host from the `--push-outcome-on-release` flag or a lifecycle hook skips the proxy, so the [egress rule](/docs/en/self-hosted-agent-proxy-setup#apply-the-runner-egress-rule) blocks it. Have the session push its work instead.

### GitHub tokens and saved credentials behind the Agent Proxy

The Agent Proxy handles a `GH_TOKEN` environment variable in a session and a saved GitHub credential in these ways:

* **A `GH_TOKEN` in a session**: the proxy removes the session's `Authorization` header on requests to github.com and its subdomains, so a `GH_TOKEN` in the session doesn't give `gh` access.
* **Saved GitHub credentials**: on github.com's REST API, the proxy refuses known requests that use a saved credential to get a token or secret, delete a repository or organization, or grant lasting access. Requests that grant lasting access include adding a key or a person, and transferring a repository. On other hosts, rely on your rules and the token's own permissions to limit the credential.
* **A GitHub token's permissions**: the proxy sends a saved credential with other requests to github.com, including changes to settings, branch protection, and webhooks. Give the token the fewest permissions it needs, and use a [request hook](/docs/en/self-hosted-agent-proxy-hooks#request-hooks) for any other policy.

### Let sessions open pull requests through the Agent Proxy

To let Claude open pull requests, give sessions access to GitHub's REST API. The `gh pr` commands fail because they call GitHub's GraphQL API, which the proxy doesn't carry. For runners with Anthropic-managed git, see [when Claude gets the built-in `gh api` command](/docs/en/self-hosted-environments-deploy#github-api-access-without-the-github-cli).

On runners without Anthropic-managed git, add two credentials with a [GitHub token without admin rights](/docs/en/self-hosted-agent-proxy#where-the-agent-proxy-gets-credentials) to a [bundle that applies to their sessions](/docs/en/self-hosted-agent-proxy-setup#hosts-that-sessions-reach-through-the-agent-proxy):

* **REST API calls**: a **Bearer** credential for `api.github.com`. Claude can then call the API with `curl`.
* **Branch pushes**: a **Basic** credential for `github.com`, with `x-access-token` as the username and the token as the password.

If you [restrict the credentials' methods](https://claude.com/docs/claude-tag/admins/add-connections#restrict-by-path-or-method), keep `GET` and `POST` allowed.

To let Claude use `gh api` with the **Bearer** credential, install the GitHub CLI in the runner image. Set the `GH_TOKEN` environment variable to a placeholder such as `unused` in the runner's environment, because `gh` needs a token to start.

## Run the Agent Proxy in a Kubernetes pod

You can run the [self-hosted Agent Proxy](/docs/en/self-hosted-agent-proxy) in a Kubernetes pod. The proxy is in public beta. Check [its limits](/docs/en/self-hosted-agent-proxy#limits-of-the-self-hosted-agent-proxy) before you set it up. For the steps on a Linux VM, see [Set up the self-hosted Agent Proxy](/docs/en/self-hosted-agent-proxy-setup).

Use a pod only if both of these hold before any key goes into a Secret:

* **Nothing else reads its secrets**: apart from the cluster's own controllers and administrators, no other workload or account in any cluster can read the Agent Proxy key or the proxy's Secrets. The same applies to each identity that such a workload or account can obtain. No such workload, account, or identity can obtain the proxy's or its node's cloud identity, run on its node, or reach its disk.
* **Nothing else changes it**: its images are pinned by digest. Apart from the cluster's own controllers and administrators, no other workload or account, or identity that one of them can obtain, can change its workload, config, Secrets, or service account. None of them can start or exec into pods in its namespace.

Make sure add-ons such as a network plugin can't read the proxy's Secrets, because an add-on can have access to Secrets in all namespaces by default. If you can't confirm both conditions, use a VM, and don't place the Agent Proxy key in that cluster.

If you use a pod and your runners share its cluster, also have an admission policy refuse pods in the runners' namespace that target the proxy's nodes. Expand **how to pass the secret a runner starts with** under [Limit runner privileges, secrets, and host access](/docs/en/self-hosted-agent-proxy-setup#limit-runner-privileges-secrets-and-host-access) for this step and the related namespace settings.

## Requirements for the Agent Proxy pod

In the Agent Proxy's pod, use the command and settings from the proxy's [example systemd service file](/docs/en/self-hosted-agent-proxy-setup#write-the-agent-proxy-service) for a VM. Run them as the proxy's non-root user, with the [files that the proxy reads](/docs/en/self-hosted-agent-proxy-reference#files-a-self-hosted-agent-proxy-reads).

Make the proxy's certificate authorities (CAs) and listener certificate as the [VM steps](/docs/en/self-hosted-agent-proxy-setup#make-the-agent-proxy-cas-and-listener-certificate) say, on a machine you trust. Run the CA script as yourself, with its `DEST` variable set to a new folder in your home directory and `OWNER` to your account. Delete the local private keys once they're in their Secret.

The proxy's image must meet these requirements:

* **Claude Code v2.1.352 or later, not the proxy's binary**: the `run` command downloads the binary at start into `$XDG_DATA_HOME`. It refuses a folder on that path that another user can write, such as the top folder of an `emptyDir`.
* **A user in the image**: an account entry for the proxy's user ID, or [`doctor`](/docs/en/self-hosted-agent-proxy-troubleshooting#health-checks-for-the-agent-proxy) fails its login check.
* **Auto-update off**: in the image's [settings file](/docs/en/self-hosted-agent-proxy-setup#create-the-agent-proxy-account-and-install-its-claude-code) for that user, or with the `DISABLE_AUTOUPDATER` variable in the container's environment.

### Replicas and Secrets for the Agent Proxy pod

You can run one replica of the Agent Proxy or several, and replicas can share one Agent Proxy key. A Claude Code session can reach any replica behind your Kubernetes Service or load balancer. Give the replicas the same [interception CA and listener certificate](/docs/en/self-hosted-agent-proxy-reference#files-a-self-hosted-agent-proxy-reads), [proxy settings](/docs/en/self-hosted-agent-proxy-reference#proxy-settings), [secrets file](/docs/en/self-hosted-agent-proxy-credentials#secrets-file-entries), and [request hook](/docs/en/self-hosted-agent-proxy-hooks#request-hooks).

With [`/readyz`](/docs/en/self-hosted-agent-proxy-reference#ports-health-checks-and-network) as the readiness probe, set the Service's `publishNotReadyAddresses` field to `true` for one replica, and omit it for several.

The proxy's pod must meet these requirements for its Secrets:

* **Separate Secrets**: one for the Agent Proxy key, one for the interception CA, and one for the TLS files, so you can replace one without reading the others.
* **The key's mount**: mount the key's Secret at a path other than `/etc/agent-proxy/agent-proxy-key`, because `doctor` refuses a Secret volume's linked files there. Set the `SELF_HOSTED_AGENT_PROXY_KEY_FILE` environment variable to the key file.
* **Who reads the Secrets**: the proxy's user, through each Secret's file mode or the pod's group, which no other workload or container in the pod shares.

> [!WARNING]
>
> Sessions that use the pod's cloud identity get that identity's permissions. Before you allow that, apply the [cloud identity limits](/docs/en/self-hosted-agent-proxy-credentials#cloud-identity-for-the-self-hosted-agent-proxy) and turn on [best-effort blocks on dangerous cloud calls](/docs/en/self-hosted-agent-proxy-credentials#block-dangerous-cloud-calls-from-the-proxy%E2%80%99s-identity). The limits in [Protect the Agent Proxy VM and its disk](/docs/en/self-hosted-agent-proxy-setup#protect-the-agent-proxy-vm-and-its-disk) also apply to each cluster and cloud account that hosts the proxy, a runner, or the orchestrator.

**example steps to deploy the proxy's pod, with an image and manifests**

This example runs the proxy in a namespace of its own, `agent-proxy`, for runners in the same cluster. Runners outside the cluster need an internal load balancer in place of the `ClusterIP` Service. Run each `kubectl` command from a shell with access to the cluster, and replace `<context>` with the cluster's context.

To deploy the example, follow these steps:

**1. Create the namespace and Service**

Create the Service first if its IP address goes in the listener certificate or in the runners' hosts entries. Keep it afterward, because a new Service can get a new address.

Save these manifests as `agent-proxy-service.yaml`:

```yaml theme={null}
apiVersion: v1
kind: Namespace
metadata:
  name: agent-proxy
---
apiVersion: v1
kind: ServiceAccount
metadata:
  name: agent-proxy
  namespace: agent-proxy
automountServiceAccountToken: false
---
apiVersion: v1
kind: Service
metadata:
  name: agent-proxy
  namespace: agent-proxy
spec:
  type: ClusterIP
  publishNotReadyAddresses: true
  selector:
    app: agent-proxy
  ports:
    - port: 8443
```

Apply the manifests, and note the Service's cluster IP.

**2. Store the CA and TLS files**

First confirm that the cluster meets both [pod conditions](#run-the-agent-proxy-in-a-kubernetes-pod). If you haven't yet, [run the CA script](#requirements-for-the-agent-proxy-pod).

In the script's `DEST` folder, create one Secret for the interception CA and one for the TLS files:

```bash theme={null}
kubectl --context '<context>' -n agent-proxy create secret generic agent-proxy-ca --from-file=interception-ca.pem
kubectl --context '<context>' -n agent-proxy create secret generic agent-proxy-tls --from-file=tls.crt --from-file=tls.key
```

Once both Secrets exist, delete `interception-ca.pem` and `tls.key` from the folder, and keep the `.crt` files.

**3. Save the Dockerfile**

On a Linux or macOS machine with Docker, save this `Dockerfile` in an empty folder. For Arm nodes, use `linux-arm64` here and `linux/arm64` in the build command. To verify the download, see [Binary integrity and code signing](/docs/en/setup#binary-integrity-and-code-signing).

The image has Claude Code, CA certificates, `curl`, and a user with a group of its own:

```dockerfile theme={null}
FROM debian:bookworm-slim
ARG CLAUDE_CODE_VERSION
RUN apt-get update && apt-get install -y --no-install-recommends ca-certificates curl \
 && rm -rf /var/lib/apt/lists/*
RUN curl -fsSL "https://downloads.claude.ai/claude-code-releases/${CLAUDE_CODE_VERSION:?set with --build-arg CLAUDE_CODE_VERSION}/linux-x64/claude" \
      -o /usr/local/bin/claude && chmod 755 /usr/local/bin/claude
RUN useradd --uid 10001 --user-group --create-home --home-dir /var/lib/agent-proxy agent-proxy
ENV DISABLE_AUTOUPDATER=1
USER 10001:10001
ENTRYPOINT ["/usr/local/bin/claude", "self-hosted-agent-proxy", "run"]
```

**4. Build and push the image**

In the `Dockerfile`'s folder, build the image from the `latest` channel, with your image registry as `<your-registry>`:

```bash theme={null}
docker build --pull --no-cache --platform linux/amd64 \
  --build-arg CLAUDE_CODE_VERSION="$(curl -fsSL https://downloads.claude.ai/claude-code-releases/latest)" \
  -t <your-registry>/agent-proxy:latest .
```

Then push the image with `docker push`, and copy the `sha256:` digest from the last line of the output.

**5. Save the Deployment manifest**

In the manifest, replace `<your-registry>` and `<digest>` with your image's values. Replace `<pool-label>`, `<pool-name>`, and `<pool-taint-key>` with the label and taint of a node pool that runs only the proxy.

Save the manifest as `agent-proxy-deployment.yaml`:

```yaml theme={null}
apiVersion: apps/v1
kind: Deployment
metadata:
  name: agent-proxy
  namespace: agent-proxy
spec:
  replicas: 1
  strategy:
    type: Recreate
  selector:
    matchLabels:
      app: agent-proxy
  template:
    metadata:
      labels:
        app: agent-proxy
    spec:
      serviceAccountName: agent-proxy
      automountServiceAccountToken: false
      enableServiceLinks: false
      terminationGracePeriodSeconds: 30
      nodeSelector:
        <pool-label>: <pool-name>
      tolerations:
        - key: <pool-taint-key>
          operator: Exists
          effect: NoSchedule
      securityContext:
        runAsNonRoot: true
        runAsUser: 10001
        runAsGroup: 10001
        fsGroup: 10001
        seccompProfile:
          type: RuntimeDefault
      containers:
        - name: agent-proxy
          image: <your-registry>/agent-proxy@sha256:<digest>
          securityContext:
            allowPrivilegeEscalation: false
            capabilities:
              drop: [ALL]
          env:
            - name: SELF_HOSTED_AGENT_PROXY_KEY_FILE
              value: /etc/agent-proxy-key/agent-proxy-key
            - name: SELF_HOSTED_AGENT_PROXY_CA_FILE
              value: /etc/agent-proxy-tls/interception-ca.pem
            - name: SELF_HOSTED_AGENT_PROXY_TLS_CERT_FILE
              value: /etc/agent-proxy-tls/tls.crt
            - name: SELF_HOSTED_AGENT_PROXY_TLS_KEY_FILE
              value: /etc/agent-proxy-tls/tls.key
            - name: SELF_HOSTED_AGENT_PROXY_LISTEN_ADDR
              value: ":8443"
            - name: SELF_HOSTED_AGENT_PROXY_HEALTH_ADDR
              value: ":8081"
          readinessProbe:
            httpGet:
              path: /readyz
              port: 8081
            timeoutSeconds: 5
          volumeMounts:
            - name: key
              mountPath: /etc/agent-proxy-key
              readOnly: true
            - name: tls
              mountPath: /etc/agent-proxy-tls
              readOnly: true
      volumes:
        - name: key
          secret:
            secretName: agent-proxy-key
            defaultMode: 0440
        - name: tls
          projected:
            defaultMode: 0440
            sources:
              - secret:
                  name: agent-proxy-ca
              - secret:
                  name: agent-proxy-tls
```

**6. Adapt and apply the manifest**

Use `/readyz` for readiness, not liveness. With a request hook, raise `terminationGracePeriodSeconds` to the hook's [timeout](/docs/en/self-hosted-agent-proxy-reference#proxy-settings) plus 15 seconds when that total is more than 30 seconds. For [several replicas](#replicas-and-secrets-for-the-agent-proxy-pod), raise the `replicas` field, set the `strategy` type to `RollingUpdate`, and remove `publishNotReadyAddresses` from the Service. Then apply the manifests. The pod stays in `ContainerCreating` until the key's Secret exists.

**7. Place the key**

Limit the pod's network access first, such as with the [example network policy](#network-access-for-the-agent-proxy-pod). Then [place the key](#place-an-agent-proxy-key-in-a-pod) in a Secret named `agent-proxy-key` in the `agent-proxy` namespace.

To update the proxy, follow the [update order](/docs/en/self-hosted-agent-proxy-troubleshooting#update-to-a-newer-agent-proxy-version). Keep the previous digest and its image until a session works through the new pod, so you can [roll back](/docs/en/self-hosted-agent-proxy-troubleshooting#roll-back-an-agent-proxy-update).

### Network access for the Agent Proxy pod

Give the Agent Proxy's pod a fixed address and a reachable health listener, and limit its network access:

* **A fixed address**: put a Service or internal load balancer in front of the pod, so the address that runners use stays the same when the pod is replaced. For runners in the same cluster, see the [runner egress rule](/docs/en/self-hosted-agent-proxy-setup#apply-the-runner-egress-rule).
* **The health listener**: for probes or monitoring, set the `SELF_HOSTED_AGENT_PROXY_HEALTH_ADDR` environment variable to `:8081`, because they can't reach `127.0.0.1` in the pod.
* **Inbound access**: open the listener only to your runners, or to the [TLS terminator](/docs/en/self-hosted-agent-proxy-reference#tls-terminators-in-front-of-a-self-hosted-agent-proxy) in front of it, and the health listener only to your monitoring, probes, and load balancer health checks. Give the pod no public address. Enforce this with a NetworkPolicy that your network plugin enforces over IPv4 and IPv6. For runners outside the cluster, also limit your internal load balancer's source rules to their network.
* **Outbound access**: leave it open, and block the [ranges sessions don't need](/docs/en/self-hosted-agent-proxy-reference#plan-the-agent-proxy%E2%80%99s-network). If you need an allowlist, include the proxy's outbound paths in [Network access for each machine](/docs/en/self-hosted-agent-proxy-setup#network-access-for-each-machine), without `claude.ai` and `downloads.claude.ai`. If the pod has [its own cloud identity](/docs/en/self-hosted-agent-proxy-credentials#cloud-identity-for-the-self-hosted-agent-proxy), keep the endpoint that serves its credentials reachable.

**an example network policy for the proxy's pod, and how to check it**

This policy is for runners in the same cluster, and covers each pod in the proxy's namespace, `agent-proxy` in the example. Fit it to your cluster before you apply it:

* **Runners**: the example allows pods in `claude-runners` with the `app: claude-runner` label. Add that label to the pods that your [`spawn-runner` hook](/docs/en/self-hosted-environments-configuration#the-spawn-runner-hook) starts too.
* **Blocked ranges**: list each [range to block](/docs/en/self-hosted-agent-proxy-reference#plan-the-agent-proxy%E2%80%99s-network) under `except`, for IPv4 and IPv6. Include the cluster's pod and Service ranges, its node and API server addresses, and the cloud metadata address unless the pod's identity uses it.
* **Hosts in the same cluster**: for each one that sessions call, add an `egress` item for its pods and port. If your network plugin matches cluster IPs, also allow the cluster IP of DNS and of those hosts.
* **DNS and monitoring**: match your cluster's DNS, and replace `<monitoring-namespace>`. If no monitoring or load balancer reads port `8081`, delete that whole `ingress` item, its `ports` included.

To apply and check the policy, follow these steps from a shell with access to the cluster:

**1. Save the policy**

Save the policy as `agent-proxy-network.yaml`:

```yaml theme={null}
apiVersion: networking.k8s.io/v1
kind: NetworkPolicy
metadata:
  name: agent-proxy-network
  namespace: agent-proxy
spec:
  podSelector: {}
  policyTypes: [Ingress, Egress]
  ingress:
    - from:
        - namespaceSelector:
            matchLabels:
              kubernetes.io/metadata.name: claude-runners
          podSelector:
            matchLabels:
              app: claude-runner
      ports:
        - port: 8443
    - from:
        - namespaceSelector:
            matchLabels:
              kubernetes.io/metadata.name: <monitoring-namespace>
      ports:
        - port: 8081
  egress:
    - to:
        - namespaceSelector:
            matchLabels:
              kubernetes.io/metadata.name: kube-system
          podSelector:
            matchLabels:
              k8s-app: kube-dns
      ports:
        - port: 53
          protocol: UDP
        - port: 53
          protocol: TCP
    - to:
        - ipBlock:
            cidr: 0.0.0.0/0
            except:
              - <blocked-range>
        - ipBlock:
            cidr: ::/0
            except:
              - <blocked-ipv6-range>
```

**2. Apply the policy**

Apply the saved file with `kubectl apply`.

**3. Check the policy**

Once the pod is ready, check these results:

* The `API:` line of [`doctor`](/docs/en/self-hosted-agent-proxy-troubleshooting#health-checks-for-the-agent-proxy) passes in the proxy's container.
* A runner pod can connect to the proxy's Service on port 8443, and a pod in another namespace can't.
* The proxy's container can't connect to the Kubernetes API, a host in each range you blocked, or any address of its own node.

To test a blocked host from the proxy's container, run `curl --noproxy '*' --connect-timeout 5` against an open HTTPS port, such as `10250` on the node. A certificate error shows that the connection gets through. If any check fails, fix the policy and apply it again. Some network plugins still let a pod reach its own node, so if the node's address answers, check the plugin's settings.

To remove the policy, first stop the proxy, and apply a fixed policy before you start it again.

## Place an Agent Proxy key in a pod

Before you issue the Agent Proxy key, confirm its destination: the cluster context, namespace, and Secret name. Check that `kubectl` reaches that namespace. Issue the key as the [VM steps](/docs/en/self-hosted-agent-proxy-setup#issue-and-place-the-agent-proxy-key) say, and type or paste it in your own terminal, only into a prompt that reads it without echo.

Don't write this key, or any private key, into a Secret with `kubectl apply` or `--from-literal`. By default, `kubectl apply` copies the value into an annotation, and `--from-literal` puts it on the command line.

In your own terminal, this command reads the key without echo and creates a new Secret that contains it alone:

```bash theme={null}
read -rs KEY && [ -n "$KEY" ] && printf '%s' "$KEY" | kubectl --context '<context>' -n '<namespace>' create secret generic '<secret>' --from-file=agent-proxy-key=/dev/stdin; unset KEY
```

To replace a file later, create a new Secret with the new file and each other file that the pod reads from the old Secret. Point the pod at the new Secret, and [wait for the rollout](#wait-for-an-agent-proxy-rollout-to-finish). Delete the old Secret once the `API:` line of `doctor` passes and a session works through the proxy.

Once the key is in place, check the proxy in these ways:

* Read the license and beta notices in the log of the pod's first start.
* Run the [health checks](/docs/en/self-hosted-agent-proxy-troubleshooting#health-checks-for-the-agent-proxy).
* Run the listener checks in [Start and check the Agent Proxy](/docs/en/self-hosted-agent-proxy-setup#start-and-check-the-agent-proxy).

To finish setup, [point your runners at the proxy](/docs/en/self-hosted-agent-proxy-setup#point-runners-at-the-agent-proxy).

## Wait for an Agent Proxy rollout to finish

After you change the Agent Proxy's Deployment, wait for the rollout to finish before you check the proxy. Until then, old pods can serve requests with their old settings, secrets file, and request hook, and a check can pass on one.

From a shell with access to the cluster, wait for the rollout, using your context, namespace, and Deployment name:

```bash theme={null}
kubectl --context '<context>' -n agent-proxy rollout status deployment/agent-proxy
```

After the success message, list the pods with `kubectl get pods` in the same namespace, and [check the proxy](/docs/en/self-hosted-agent-proxy-troubleshooting#health-checks-for-the-agent-proxy) once none is `Terminating`. With several replicas, check each pod by name. If the rollout keeps waiting or a pod shows `CrashLoopBackOff`, read that pod's log for the reason, such as a refused key.

## Next steps

* [Set up the self-hosted Agent Proxy](/docs/en/self-hosted-agent-proxy-setup): prerequisites, the setup steps, and pointing runners at the proxy
* [Agent Proxy reference](/docs/en/self-hosted-agent-proxy-reference): settings, exit statuses, files, ports, and refused address ranges
* [Credentials](/docs/en/self-hosted-agent-proxy-credentials): secret references, the secrets file, cloud secret managers, and the proxy's own AWS and Google Cloud identities
* [Updates and troubleshooting](/docs/en/self-hosted-agent-proxy-troubleshooting): new versions, the key, the serving CA, rollbacks, health checks, and error messages
* [Deploy self-hosted environments to production](/docs/en/self-hosted-environments-deploy): hardening, egress, and git for the runner fleet