# Request hooks and redaction for the self-hosted Agent Proxy
Source: https://code.claude.com/docs/en/self-hosted-agent-proxy-hooks

Write a request hook for the self-hosted Agent Proxy, redact header and query values in the proxy's checks, or strip headers from requests.

Write, test, and install a request hook that blocks or answers requests through the [self-hosted Agent Proxy](/docs/en/self-hosted-agent-proxy). You can also [redact header and query values](#redact-or-strip-header-and-query-values) in the checks the proxy sends to Anthropic, or strip headers from requests.

## Request hooks

A request hook is one optional executable named `request`, in the folder that the `SELF_HOSTED_AGENT_PROXY_HOOKS_DIR` environment variable names. It's a program, or a script whose interpreter is on the proxy's machine. The hook runs before Anthropic checks the request, and can block the request or answer it. Put every rule in one hook, and select rules by the request's host.

The proxy runs the hook on requests to hosts other than `api.anthropic.com`, on any port, IPv4 addresses included, and on plain HTTP requests too. It decrypts every connection the hook covers. On a port other than 443, a tunnel counts as plain HTTP unless the client opens it with a TLS handshake.

## Where a request hook lives

The Agent Proxy looks for the request hook once, at start, and runs one only when the `SELF_HOSTED_AGENT_PROXY_HOOKS_DIR` environment variable says where it is.

Set the variable and install the hook on a VM or in Kubernetes:

* **On a VM**: add the variable to the proxy's unit, its systemd service file, as [Run the Agent Proxy as a service](/docs/en/self-hosted-agent-proxy-reference#run-the-agent-proxy-as-a-service) says. Install the hook 755 `root:root` in a folder of mode 755 `root:root`, such as `/etc/agent-proxy/hooks`, so the proxy's account can run it but not change it.
* **In Kubernetes**: add the variable to the pod spec's `env`. Make the folder in the image, and mount the hook into it from a ConfigMap marked `immutable: true`, as the one file `request`, with `subPath: request` and `defaultMode: 0755`.

The proxy refuses to start if `request` isn't a regular file with an execute bit. It also refuses if the folder, `request`, or any directory above them is group- or world-writable, or owned by anyone but root or the proxy's account. If the folder or `request` doesn't exist, the proxy starts without a hook and logs `agent_proxy_hook_missing`.

## What a request hook reads

The Agent Proxy runs the request hook as the proxy's account, with no arguments and no shell, and with `/` as the working directory. The hook reads the request on standard input, as HTTP/1.1:

* **The request line**: the target in absolute form, with its scheme, host, and port, such as `GET https://git.example.com:443/org/repo/info/refs?service=git-upload-pack HTTP/1.1`. The host is lowercase, without a trailing dot, with an international name in punycode (`xn--`). The query has its real values, redacted parameters included.
* **The headers**: `Host`, then the headers the session sent, without `Proxy-Authorization` or a header in `SELF_HOSTED_AGENT_PROXY_STRIP_HEADERS`. The session's `Authorization` and redacted headers come with their real values. A repeated header comes as one line, with the value that the proxy forwards.
* **The body**: after an empty line, up to the limit in [`SELF_HOSTED_AGENT_PROXY_HOOK_MAX_BODY_BYTES`](/docs/en/self-hosted-agent-proxy-reference#proxy-settings). A chunked body comes as one chunk. A longer body is truncated for the hook only, and the proxy still forwards the whole body. If the body arrives too slowly, the proxy answers 503 without running the hook.

The hook's environment has three variables: `PATH=/usr/local/bin:/usr/bin:/bin`, `CLAUDE_AGENT_PROXY_REQUEST_ID`, and `CLAUDE_AGENT_PROXY_BODY_TRUNCATED` set to `1` or `0`. The hook doesn't get the [session's credential](/docs/en/self-hosted-agent-proxy-data#request-details-in-each-check).

## How a request hook answers

A request hook answers with its exit code:

* **0 passes**: Anthropic checks the request, as it does without a hook. A hook doesn't need to read standard input to the end.
* **2 blocks**: the session receives a 403, with what the hook wrote on standard error as the body. The body is empty when the hook wrote nothing there. On exit 0 or 2, the proxy ignores standard output.
* **3 responds**: the proxy sends what the hook wrote on standard output to the session, byte for byte, as the whole response, then closes the connection. The proxy adds nothing and checks only that the output isn't empty, so write a complete HTTP/1.1 response.
* **Anything else answers 503**: another exit code, a signal, exit 3 with no output, or no exit within the [timeout](/docs/en/self-hosted-agent-proxy-reference#proxy-settings). At the timeout, the proxy kills the hook's process group. The request doesn't fall back to Anthropic's check.

A hook's answer can't add credentials to the request, change its headers, or change where the proxy sends it.

## Rules for a request hook

Follow these rules when you write a request hook:

* **Install only a hook you trust**: the hook sees each session's `Authorization` and bodies and can read the proxy's own files, its key included. Don't let it log or store them.
* **Fail closed**: an exit 0 passes the request even if a program the hook started was killed. Put `|| exit 1` on every read and command, and avoid pipelines, because in `sh` a pipeline's status is its last command's alone. With `grep`, treat only exit 1 as no match.
* **Parse as the proxy forwards**: read the input as bytes, split lines at CRLF only, and split the request line at the ASCII space only. In Go, parse the query with `url.ParseQuery`, and block the request if it returns an error. If a rule checks bodies, read the body even without a `Content-Length` header, because a chunked body comes without it.
  * **Read once**: after the request line, read the headers and body you check with one command, because a later read of standard input can miss them.
* **Queries that servers read differently**: if a rule checks the query, block a query with a raw `#` or `;`, a byte above `0x7F`, or a broken percent escape before you parse it. If a rule checks a parameter, also block a query that repeats that parameter.

### Methods, hosts, and paths a hook matches

Match your request hook's rules to what the server routes on:

* **Method and path overrides**: a server can use the method or path named in a header such as `X-HTTP-Method-Override` or `X-Original-URL`. If a hook rule matches on method or path, or a [Claude Tag bundle](https://claude.com/docs/claude-tag/concepts/glossary#bundle) has method or path limits, [strip](#redact-or-strip-header-and-query-values) the override headers that the server honors. For example, list `X-HTTP-Method*`, `X-Method-Override`, `X-Original-*`, and `X-Rewrite-URL` in `SELF_HOSTED_AGENT_PROXY_STRIP_HEADERS`.
* **`_method` parameters**: for a host that honors a `_method` parameter, match the rule to how that server reads it.
* **Host names as sent**: the hook gets the host name or IPv4 address that the client sent, so a rule on one host name covers only that name. If a block must cover the server, pass only the hosts you list and block the rest.
* **Paths and queries still percent-encoded**: a server can decode the target, drop dot segments, repeated slashes, or `;` parameters, or ignore letter case before it routes the request. Match the form the server routes on and block a path that's still encoded after one decode, or pass only the targets you list and block the rest.

### Truncated bodies, answers, and speed of a hook

When you write a request hook, plan for truncated bodies, answers, and load:

* **A truncated body**: when `CLAUDE_AGENT_PROXY_BODY_TRUNCATED` is `1`, the proxy still forwards the whole body. If a rule reads the body, block such a request.
* **Answer only what any client may see**: a block or an answer comes before any session is checked, so include only what you'd give any client that can reach the proxy. Escape any request text you put in a response.
* **Keep it fast**: past `SELF_HOSTED_AGENT_PROXY_HOOK_MAX_PROCESSES` runs at once, requests wait, and the proxy answers 503 if no run ends within the [timeout](/docs/en/self-hosted-agent-proxy-reference#proxy-settings).

## Example request hook

This example hook blocks requests with the `DELETE` method to `git.example.com` or to any IPv4 address, and passes everything else on. It assumes the `SELF_HOSTED_AGENT_PROXY_STRIP_HEADERS` environment variable names the [override headers](#methods-hosts-and-paths-a-hook-matches) `X-HTTP-Method*`, `X-Method-Override`, `X-Original-*`, and `X-Rewrite-URL`:

```sh theme={null}
#!/bin/sh
read -r method target _ || exit 1
host=${target#*://}
host=${host%%[:/]*}
case "$host" in
git.example.com) ;;
*[!0-9.]*) exit 0 ;;
esac
if [ "$method" = DELETE ]; then
  echo "deletes are blocked by our proxy rules" >&2
  exit 2
fi
exit 0
```

### Test a request hook

Test a request hook before the Agent Proxy starts with it, once you have [installed and read it](#install-a-request-hook). In the command, replace `<hooks folder>` with the path of the folder you installed the hook in.

As the proxy's account, pipe a sample request into the hook with the two `CLAUDE_AGENT_PROXY_*` environment variables set:

```sh theme={null}
printf '%s\r\n' 'GET https://git.example.com:443/ HTTP/1.1' 'Host: git.example.com' '' | env -i PATH=/usr/local/bin:/usr/bin:/bin CLAUDE_AGENT_PROXY_REQUEST_ID=0 CLAUDE_AGENT_PROXY_BODY_TRUNCATED=0 <hooks folder>/request
```

Run `echo $?` right after the command to see the exit code. The test succeeds when the hook exits 0, 2, or 3 well within its [timeout](/docs/en/self-hosted-agent-proxy-reference#proxy-settings). On exit 3, it must have written a complete HTTP response.

## Install a request hook

Install a new or changed request hook where the running proxy doesn't use it yet, because the proxy runs `request` on each request.

To install the hook, follow these steps:

**1. Install the hook in a new folder or ConfigMap**

Install `request` in a new root-owned hooks folder, or a new ConfigMap, as [Where a request hook lives](#where-a-request-hook-lives) says.

**2. Read and test the hook**

Read the hook before its first run, test runs included: the whole installed `request` file, or the ConfigMap's `request` data, and any file it runs. Check it against [Rules for a request hook](#rules-for-a-request-hook), then [test it](#test-a-request-hook).

**3. Point the proxy at the hook**

Point the `SELF_HOSTED_AGENT_PROXY_HOOKS_DIR` [environment variable](/docs/en/self-hosted-agent-proxy-reference#run-the-agent-proxy-as-a-service) at the new folder, or the pod's mount at the new ConfigMap, and restart the proxy. If the proxy stays down [longer than a runner's lease](/docs/en/self-hosted-agent-proxy-deploy#outages-for-runners-that-register-through-the-agent-proxy), the runner can exit and interrupt its sessions. To restart it in Kubernetes, roll out the changed pod spec, and [wait for the rollout](/docs/en/self-hosted-agent-proxy-deploy#wait-for-an-agent-proxy-rollout-to-finish).

**4. Check the proxy's log**

Check that the proxy's log from that start, through its `agent_proxy_listening` line, has no `agent_proxy_hook_missing` line.

**5. Send a test request**

From a session, send one request that the hook blocks or answers, to a path that doesn't exist or another safe target. Check that its `agent_proxy_hook_answered` log line has a `reason` of `block` or `respond`. A 403 alone can also come from Anthropic's check.

With a request hook, request bodies and the hook's output pass through files in the proxy's temporary folder, `TMPDIR`, by default `/tmp`. Put that folder on a disk you trust, with room for `SELF_HOSTED_AGENT_PROXY_HOOK_MAX_PROCESSES` bodies at the hook's body limit, plus that output.

## Redact or strip header and query values

To keep a header value out of [Anthropic's check](/docs/en/self-hosted-agent-proxy-data#request-details-in-each-check), redact or strip it. You can also redact query values, on a [best-effort basis](#limits-of-query-redaction).

Each redact or strip setting is an environment variable. Before you redact a value, check its [effect on bundle rules](#effect-of-redaction-on-bundle-rules). Then set the variable in the proxy's [systemd service file or pod spec](/docs/en/self-hosted-agent-proxy-reference#run-the-agent-proxy-as-a-service), and restart the proxy.

The following table shows what the check, the host, and your [request hook](#request-hooks) get with each setting:

| Setting | What Anthropic's check gets | What the host and your request hook get |
| :- | :- | :- |
| `SELF_HOSTED_AGENT_PROXY_REDACT_HEADERS` | Each listed header with `redacted-by-agent-proxy` as its value | The real value |
| `SELF_HOSTED_AGENT_PROXY_REDACT_QUERY_KEYS` | Each listed query parameter with `redacted-by-agent-proxy` as its value, on a [best-effort basis](#limits-of-query-redaction) | The real value |
| `SELF_HOSTED_AGENT_PROXY_STRIP_HEADERS` | The header's name only | The session's header removed from every request the proxy decrypts. The host still gets a header that a saved credential sets. |

The two redact settings don't apply to request paths or to the [GitHub traffic the proxy relays](/docs/en/self-hosted-agent-proxy-data#github-traffic-the-proxy-relays), which goes to Anthropic with its values. Redaction doesn't change the values in a request the proxy forwards. In a request to one of Anthropic's own hosts, the real values of what you redact still reach Anthropic or [the provider that serves the site](/docs/en/self-hosted-agent-proxy-data#request-details-in-each-check).

### Limits of query redaction

Redaction of query values is best effort. For example, it applies to the parameter names you list, so a secret elsewhere in the URL reaches Anthropic's check. Such a secret can be in the path, inside another parameter's value, or under a [differently spelled name](#names-to-check-before-you-redact-or-strip-a-value). Keep secrets out of URLs where you can.

### Names to check before you redact or strip a value

Each redact or strip setting takes a comma-separated list of names, such as `Cookie,X-Api-Key` or `api_key`. Only the strip setting takes a prefix ending in `*`, so list each name in full in a redact setting. Header and query parameter names match in any letter case. For a query parameter, list each spelling that your tools send, such as `api_key` and `api-key`.

Some names stop the proxy from starting or break your tools, so check each name before you list it:

* **Names the redact settings refuse**: the proxy refuses to start if a redact setting lists one of these names:
  * **Headers**: one that Anthropic's check reads or that frames the request, such as `Content-Type`, `Content-Length`, `User-Agent`, `Origin`, or a method or path override. The proxy also refuses a name that contains `*`, and `Authorization`, whose value it removes from every check.
  * **Query parameters**: `x-id`, `uploadType`, `alt`, and `predefinedAcl`, in any letter case.
* **Unencoded queries**: with query redaction on, the proxy answers 400 to a query with a raw `;` or `#` beside a listed parameter. Have your tools send them as `%3B` and `%23`. The proxy also answers 400 to a broken percent escape in any parameter's name or in a listed parameter's value.
* **Headers your tools need**: list in `SELF_HOSTED_AGENT_PROXY_STRIP_HEADERS` only headers that no tool in your sessions needs. Stripping also applies to calls to the Anthropic API, so if you list `Authorization`, [register runners directly](/docs/en/self-hosted-agent-proxy-deploy#register-a-runner-directly-with-anthropic).

### Effect of redaction on bundle rules

Before you redact a value, check the rules in your [Claude Tag bundles](https://claude.com/docs/claude-tag/concepts/glossary#bundle), and don't redact a value they compare. Anthropic's check sees `redacted-by-agent-proxy` in place of each redacted value, which changes how your rules behave:

* **Rules that compare the value**: a rule that blocks requests by comparing a redacted value stops matching, so it no longer blocks them.
* **Negated comparisons**: a rule written with `!=` or another negated test matches every request that has the redacted header or parameter.
* **Presence checks**: a rule that tests only whether the header or parameter exists behaves as before.

## Next steps

* [What the self-hosted Agent Proxy sends to Anthropic](/docs/en/self-hosted-agent-proxy-data): data flow, request checks, API calls, and GitHub traffic
* [Agent Proxy reference](/docs/en/self-hosted-agent-proxy-reference): settings, exit statuses, files, ports, and refused address ranges
* [Updates and troubleshooting](/docs/en/self-hosted-agent-proxy-troubleshooting): new versions, the key, the serving CA, rollbacks, health checks, and error messages