# Self-hosted Agent Proxy reference
Source: https://code.claude.com/docs/en/self-hosted-agent-proxy-reference

Reference for the self-hosted Agent Proxy: settings, files, service setup, ports, and network.

Look up the [self-hosted Agent Proxy](/docs/en/self-hosted-agent-proxy)'s settings, files, service setup, ports, and network. To set the proxy up, see [Set up the self-hosted Agent Proxy](/docs/en/self-hosted-agent-proxy-setup).

## Proxy settings

The following table lists the settings that the Agent Proxy reads from environment variables when it starts:

| Variable | Default | What it sets |
| :- | :- | :- |
| `SELF_HOSTED_AGENT_PROXY_KEY_FILE` | `/etc/agent-proxy/agent-proxy-key`, set by `run` | Path of the Agent Proxy key file |
| `SELF_HOSTED_AGENT_PROXY_CA_FILE` | Required | Path of the PEM file for the interception certificate authority (CA) |
| `SELF_HOSTED_AGENT_PROXY_LISTEN_ADDR` | `:8080` | The listener's `host:port` or `:port` |
| `SELF_HOSTED_AGENT_PROXY_HEALTH_ADDR` | `:8081` | The health listener's `host:port` or `:port`, on another port than the listener |
| `SELF_HOSTED_AGENT_PROXY_TLS_CERT_FILE` | None | Path of the listener certificate |
| `SELF_HOSTED_AGENT_PROXY_TLS_KEY_FILE` | None | Path of the listener certificate's private key |
| `SELF_HOSTED_AGENT_PROXY_TLS_TERMINATED_IN_FRONT` | `false` | `true` when a load balancer or another proxy in front of this one terminates TLS. See [TLS terminators in front of a self-hosted Agent Proxy](#tls-terminators-in-front-of-a-self-hosted-agent-proxy). |
| `SELF_HOSTED_AGENT_PROXY_DISABLE_STRONG_TLS` | `false` | `true` to use the TLS key exchange of earlier proxy releases with hosts and with programs in sessions. See [TLS failures with a new or updated Agent Proxy](/docs/en/self-hosted-agent-proxy-troubleshooting#tls-failures-with-a-new-or-updated-agent-proxy). |
| `SELF_HOSTED_AGENT_PROXY_SECRETS_FILE` | None | Path of the [secrets file](/docs/en/self-hosted-agent-proxy-credentials#secrets-file-entries) |
| `SELF_HOSTED_AGENT_PROXY_ACCEPT_INLINE_SECRETS` | `true` | `false` to refuse the secrets and tokens that Anthropic sends from credentials saved in your organization's settings on claude.ai. See [Refuse secrets from your organization's settings](/docs/en/self-hosted-agent-proxy-credentials#refuse-secrets-from-your-organization%E2%80%99s-settings). |
| `SELF_HOSTED_AGENT_PROXY_BLOCK_DANGEROUS_CLOUD_CALLS` | None | `all`, or a comma-separated list of `secrets`, `credentials`, `compute`, `storage`, and `read-only`: types of call to refuse, on a best-effort basis, when sessions make them as the proxy's cloud identity. `storage` and `all` can also refuse S3 and Cloud Storage copies made with other credentials. See [Block dangerous cloud calls from the proxy's identity](/docs/en/self-hosted-agent-proxy-credentials#block-dangerous-cloud-calls-from-the-proxy%E2%80%99s-identity). |
| `SELF_HOSTED_AGENT_PROXY_STRIP_HEADERS` | None | Comma-separated names of more request headers to remove before a request is forwarded. A name ending in `*` names a prefix. See [Redact or strip header and query values](/docs/en/self-hosted-agent-proxy-hooks#redact-or-strip-header-and-query-values). |
| `SELF_HOSTED_AGENT_PROXY_REDACT_HEADERS` | None | Headers whose values Anthropic's checks get as `redacted-by-agent-proxy`. A rule that blocks requests by comparing a redacted value stops matching. See [Redact or strip header and query values](/docs/en/self-hosted-agent-proxy-hooks#redact-or-strip-header-and-query-values). |
| `SELF_HOSTED_AGENT_PROXY_REDACT_QUERY_KEYS` | None | Query parameters whose values Anthropic's checks get as `redacted-by-agent-proxy`, on a [best-effort basis](/docs/en/self-hosted-agent-proxy-hooks#limits-of-query-redaction). A rule that blocks requests by comparing a redacted value stops matching. See [Redact or strip header and query values](/docs/en/self-hosted-agent-proxy-hooks#redact-or-strip-header-and-query-values). |
| `SELF_HOSTED_AGENT_PROXY_EXTRA_ALLOWED_ORG_IDS` | None | Comma-separated IDs of other Anthropic organizations whose API keys programs in sessions can use. See [Allow API keys from other organizations through the Agent Proxy](#allow-api-keys-from-other-organizations-through-the-agent-proxy). |
| `SELF_HOSTED_AGENT_PROXY_HOOKS_DIR` | None | Absolute path of the [hooks folder](/docs/en/self-hosted-agent-proxy-hooks#where-a-request-hook-lives) |
| `SELF_HOSTED_AGENT_PROXY_HOOK_TIMEOUT_SEC` | `30` | How long one run of the [request hook](/docs/en/self-hosted-agent-proxy-hooks#request-hooks) may take, in whole seconds from 1 to 240 |
| `SELF_HOSTED_AGENT_PROXY_HOOK_MAX_PROCESSES` | `64` | How many runs of the request hook may be in progress at the same time, from 1 to 1024 |
| `SELF_HOSTED_AGENT_PROXY_HOOK_MAX_BODY_BYTES` | 64 MiB | The most bytes of a request's body that the request hook is shown. Set a whole number of bytes. `0` shows every body whole. |
| `SELF_HOSTED_AGENT_PROXY_LOG_LEVEL` | `info` | `info` or `debug`. Use `debug` only while you investigate a problem. |
| `SELF_HOSTED_AGENT_PROXY_LOG_FILE` | None | Absolute path of a file to append log lines to, in place of standard error |
| `GOMEMLIMIT` | None | The memory limit of the proxy's runtime, such as `2GiB` |
| `GOOGLE_APPLICATION_CREDENTIALS` | None | Path of a [credential file](/docs/en/self-hosted-agent-proxy-credentials#google-cloud-identity-for-the-agent-proxy) for the proxy's Google Cloud identity, in place of the metadata server |
| `AWS_EC2_METADATA_SERVICE_ENDPOINT` | None | On AWS, a moved instance metadata service: an `http://` or `https://` URL whose host is an IP address. A host name is refused. The proxy doesn't send session traffic to this address. |
| `GCE_METADATA_HOST` | `169.254.169.254` | On Google Cloud, the metadata server's IP address, with an optional port. Put an IPv6 address in brackets. A host name is refused, and the proxy doesn't send session traffic to this address. |

The listener needs TLS unless it's on a loopback IP address. With the defaults alone the proxy doesn't start, because `:8080` listens on every interface.

Set up TLS in only one of these ways:

* **TLS at the listener**: set both the `SELF_HOSTED_AGENT_PROXY_TLS_CERT_FILE` and `SELF_HOSTED_AGENT_PROXY_TLS_KEY_FILE` environment variables.
* **TLS in front of the proxy**: behind a [TLS terminator](#tls-terminators-in-front-of-a-self-hosted-agent-proxy), set the `SELF_HOSTED_AGENT_PROXY_TLS_TERMINATED_IN_FRONT` environment variable to `true`.

Set up the log file, identity headers, and connection limit with these points in mind:

* **The log file**: the proxy doesn't rotate or cap the file that `SELF_HOSTED_AGENT_PROXY_LOG_FILE` names, so rotate it with a tool such as logrotate, using `copytruncate`.
* **Identity headers**: if a sign-in proxy or load balancer in front of the proxy adds headers that identify a user, such as `X-Forwarded-User`, list them in `SELF_HOSTED_AGENT_PROXY_STRIP_HEADERS`.
* **Connections**: the proxy serves at most 1024 connections at once. With `GOMEMLIMIT` set, it serves at most one connection for each 4 MiB of the limit.

### Allow API keys from other organizations through the Agent Proxy

When a program in a session calls the Claude API with another organization's key, the call can fail with a 403. Your Claude Console API keys count as another organization's, because sessions run in your claude.ai organization. The claude.ai setting that [allows API keys from other organizations](/docs/en/cloud-environments#allow-keys-from-other-organizations) doesn't apply to sessions behind the proxy.

To allow an organization, add its full ID (UUID) to the `SELF_HOSTED_AGENT_PROXY_EXTRA_ALLOWED_ORG_IDS` [environment variable](#run-the-agent-proxy-as-a-service) on every copy of the proxy, then restart the proxy. A Console organization's ID is at [platform.claude.com/settings/organization](https://platform.claude.com/settings/organization).

> [!WARNING]
>
> List only organizations you control, because every session behind the proxy can send data to a listed organization.

[Some calls](/docs/en/self-hosted-agent-proxy-troubleshooting#claude-api-errors-for-programs-in-a-session) with a listed organization's key can still fail. If a program needs them, run it outside the session.

### Exit statuses when the Agent Proxy fails to start

When the Agent Proxy fails to start, `claude self-hosted-agent-proxy run` exits with one of these statuses:

* **2**: a missing or invalid setting, or a log file or hooks folder the proxy can't use. The message, such as `invalid setting: SELF_HOSTED_AGENT_PROXY_CA_FILE: required`, names the variable but not its value.
* **78**: a refusal that no restart fixes, such as a missing Agent Proxy key or a mistyped `run` command. When `run` has to download the proxy, an expired or mistyped key or a version no longer supported also exits 78. When the proxy is already downloaded, a refused key shows as [`/readyz` answering 503](/docs/en/self-hosted-agent-proxy-troubleshooting#errors-from-the-agent-proxy).
* **1**: any other failure, such as a failed download or a CA file the proxy can't load.

## Files a self-hosted Agent Proxy reads

The Agent Proxy reads the files that its settings name and the `file:` paths in its [secrets file](/docs/en/self-hosted-agent-proxy-credentials#secrets-file-entries), so its account must be able to read all of them:

* **Agent Proxy key**: store it in a file only the proxy's account can read. To change it, see [Replace the Agent Proxy key](/docs/en/self-hosted-agent-proxy-troubleshooting#replace-the-agent-proxy-key).
* **Interception CA**: one PEM file with a CA certificate and its unencrypted RSA private key, of at least 2048 bits. The certificate must be a CA (`basicConstraints=critical,CA:TRUE`), allow certificate signing, and carry a subject key identifier. The proxy uses this CA to sign a certificate for each host a session reaches, so sessions trust this CA's certificate, not its key.
* **Listener certificate and key**: PEM files. The certificate is signed by the serving CA, allows `serverAuth`, and contains each address that runners connect to in its subject alternative names, as a `DNS:` or `IP:` entry. The serving CA's certificate is a CA (`basicConstraints=critical,CA:TRUE`) that allows certificate signing. Not needed when the listener is on a loopback IP address, or behind a [TLS terminator](#tls-terminators-in-front-of-a-self-hosted-agent-proxy).
* **Secrets file**: optional. See [Secret references](/docs/en/self-hosted-agent-proxy-credentials#secret-references).

When Claude Code downloads the proxy, it prints the license and beta notices, to the log when the proxy runs as a service. After the first download, `LICENSE.txt` and `THIRD_PARTY_NOTICES.txt` are beside the downloaded proxy in `claude-agent-proxy/versions/<version>/`. That folder is under the proxy account's `$XDG_DATA_HOME`, which is `~/.local/share` by default.

### Certificates the Agent Proxy trusts

To trust a host with a private CA, add that CA's certificate to the trust store of the proxy's machine, then [restart the proxy](/docs/en/self-hosted-agent-proxy-deploy#outages-for-runners-that-register-through-the-agent-proxy). The proxy verifies the Anthropic API and the hosts that your sessions call with the machine's trusted certificates, and also honors `SSL_CERT_FILE` and `SSL_CERT_DIR`. A minimal container image must include CA certificates. For a pod, add the private CA to the image's trust store.

## Run the Agent Proxy as a service

To change an Agent Proxy setting, edit its environment variable, then restart the proxy. If the proxy stays down [longer than a runner's lease](/docs/en/self-hosted-agent-proxy-deploy#outages-for-runners-that-register-through-the-agent-proxy), the runner can exit and interrupt its sessions.

Edit the variable on a VM or in Kubernetes:

* **On a VM**: run `sudo systemctl edit agent-proxy`, set the variable's whole value in an `Environment=` line under a `[Service]` line, and restart the proxy. That line overrides the same variable in the service file. If an `EnvironmentFile=` file sets the variable, edit it there, because that file overrides every `Environment=` line.
  * **Edits to the service file itself**: run `sudo systemctl daemon-reload` before the restart.
* **In Kubernetes**: edit the pod spec's `env` field, roll out the changed pod spec, and [wait for the rollout](/docs/en/self-hosted-agent-proxy-deploy#wait-for-an-agent-proxy-rollout-to-finish).

If a [corporate egress proxy](#plan-the-agent-proxy%E2%80%99s-network) URL contains a password, put it in an `EnvironmentFile=` that only root can read, or read it from a Secret with `secretKeyRef`.

Keep the restart, stop, and out-of-memory lines in the [example unit](/docs/en/self-hosted-agent-proxy-setup#write-the-agent-proxy-service). Add lines with `sudo systemctl edit agent-proxy` when you need a request hook or a port below 1024:

* **A request hook**: add `Environment=SELF_HOSTED_AGENT_PROXY_HOOKS_DIR=/etc/agent-proxy/hooks`, and raise `TimeoutStopSec` to the request hook's timeout plus 15 seconds when that total is more than 30 seconds.
* **A port below 1024**: add `AmbientCapabilities=CAP_NET_BIND_SERVICE`. The proxy doesn't need root.

### TLS terminators in front of a self-hosted Agent Proxy

If you set `SELF_HOSTED_AGENT_PROXY_TLS_TERMINATED_IN_FRONT=true`, runners' and sessions' credentials, the secret a runner starts with included, cross the hop from the terminator to the listener in plain HTTP. Keep that hop on loopback, or on a private network that only the terminator can reach.

Behind a terminator, change the proxy's settings and the certificates you use:

* **Proxy settings**: the proxy has no certificate or key of its own. Leave `SELF_HOSTED_AGENT_PROXY_TLS_CERT_FILE` and `SELF_HOSTED_AGENT_PROXY_TLS_KEY_FILE` out of its unit or pod spec, or the proxy refuses to start.
* **Certificates**: wherever a step checks or installs `tls.crt` or `serving-ca.crt`, use the terminator's certificate and the CA that signs it. The certificate still names the host that runners use, and the interception CA is unchanged. If the terminator's CA is public, runners need nothing extra in their system CA bundle for it.

## Ports, health checks, and network

A self-hosted Agent Proxy has two listeners:

* **Listener** (`SELF_HOSTED_AGENT_PROXY_LISTEN_ADDR`): runners and sessions connect here, as to an HTTPS proxy.
* **Health listener** (`SELF_HOSTED_AGENT_PROXY_HEALTH_ADDR`): plain HTTP, best kept on `127.0.0.1`, or reachable only from your monitoring, probes, and load balancer health checks. `GET /healthz` answers 200 while the process runs, and `GET /readyz` answers 200 once Anthropic has accepted a heartbeat.

If you run several copies of the proxy behind a load balancer, have the load balancer take out a copy whose `/readyz` answers 503. If you run one copy, keep it in, because it keeps taking connections until shutdown.

On `SIGTERM`, `SIGINT`, or `SIGHUP`, the proxy lets requests in flight finish for up to 15 seconds, and exits within about 25 seconds. With a request hook installed, it waits up to the hook's timeout plus 5 seconds instead, when that is longer.

### Plan the Agent Proxy's network

Set the rules in [Network access for each machine](/docs/en/self-hosted-agent-proxy-setup#network-access-for-each-machine), with these points in mind:

* **Inbound**: allow the listener, or the TLS terminator in front of it, only from your [runners](/docs/en/self-hosted-environments#key-concepts), and block all other clients.
* **Outbound**: leave it open, and let your [Claude Tag bundles](https://claude.com/docs/claude-tag/concepts/glossary#bundle) decide which hosts sessions reach beyond [Anthropic hosts allowed by default](#anthropic-hosts-allowed-by-default).
* **Ranges sessions don't need**: the proxy [connects to private address ranges](#cloud-services-and-refused-address-ranges), so block new connections to ranges such as a cluster's control plane, admin and production networks, and your runners' network. If your cloud or platform's metadata address isn't link-local, block it too, unless the proxy's cloud identity needs it. Keep the proxy's outbound paths and its cloud credentials endpoint reachable. In your bundles, also [check broad domains](/docs/en/self-hosted-agent-proxy-setup#hosts-that-sessions-reach-through-the-agent-proxy).
* **A corporate egress proxy**: give the proxy's machine a direct route to the hosts that your sessions call and to the Anthropic API. The proxy connects directly and ignores `HTTPS_PROXY` and `NO_PROXY` when it makes OAuth 2.0 token requests or forwards traffic, including Anthropic API calls from runners and sessions. Token requests with a Google Cloud service account key from a [secret reference](/docs/en/self-hosted-agent-proxy-credentials#secret-references) also connect directly.

  The proxy's own HTTPS calls to the Anthropic API, to AWS, and to Google Cloud for its [cloud identity](/docs/en/self-hosted-agent-proxy-credentials#google-cloud-identity-for-the-agent-proxy) and Secret Manager follow `HTTPS_PROXY` and `NO_PROXY`. [GitHub traffic that the proxy relays](/docs/en/self-hosted-agent-proxy-data#github-traffic-the-proxy-relays) follows them too.

## Cloud services and refused address ranges

If the proxy uses its cloud identity, a secret manager, OAuth 2.0 client credentials, or JWT bearer credentials, also allow outbound access to the services it calls for them. These include AWS STS and Secrets Manager, Google Cloud's token hosts and `secretmanager.googleapis.com`, and each OAuth credential's token URL. For a Google Cloud service account key from a [secret reference](/docs/en/self-hosted-agent-proxy-credentials#secret-references), allow `oauth2.googleapis.com`.

The proxy refuses to send session requests to loopback addresses on its machine, to link-local and known cloud metadata addresses, and to other special-purpose ranges. These include `198.18.0.0/15` and the IPv6 ranges that embed an IPv4 address: NAT64, 6to4, and Teredo. It does connect to private address ranges, so sessions can call hosts inside your network.

## Anthropic hosts allowed by default

By default, a session behind a self-hosted Agent Proxy can reach some Anthropic hosts that no [Claude Tag bundle](https://claude.com/docs/claude-tag/concepts/glossary#bundle) allows, depending on your organization and the kind of session. The proxy forwards requests to these hosts without adding a credential.

The default includes these hosts:

* **`*.frame.claudeusercontent.com`**: the [Artifact](/docs/en/artifacts) host, which also serves pages that people outside your organization publish
* **`code.claude.com`**: the Claude Code documentation
* **`claude.com/docs`, `claude.com/blog`, and `claude.com/resources/articles`**: `GET` and `HEAD` requests over HTTPS

By default, requests to the Artifact host and `code.claude.com` aren't limited to `GET` and `HEAD` and can carry a body. If you limit a listed host's methods or paths with a [domain entry](https://claude.com/docs/claude-tag/admins/add-connections#add-a-domain) in a bundle, sessions the bundle applies to get only what your bundles allow for that host.

You can block requests to hosts allowed by default in the following ways:

* **Block a host in a bundle**: add the host to a bundle as a blocked domain. The block overrides the default in sessions that the bundle applies to. If another bundle allows the same host, check [which entry takes precedence](https://claude.com/docs/claude-tag/admins/attach-to-scope#allowed-and-blocked-domains). If you block `claude.com` with no path pattern, you block every path on it.

  Sessions outside Slack that use a person's own claude.ai account, such as claude.ai/code sessions or [cloud scheduled tasks](/docs/en/routines), get the block when the bundle's [**Everywhere** switch](/docs/en/self-hosted-agent-proxy#which-sessions-get-bundle-credentials) is on.

* **Use a request hook**: to block these hosts in sessions with or without a bundle, write a [request hook](/docs/en/self-hosted-agent-proxy-hooks#request-hooks) and check [how it matches hosts](/docs/en/self-hosted-agent-proxy-hooks#methods-hosts-and-paths-a-hook-matches).

Blocking the Artifact host doesn't turn off the Artifact tool. To turn off the tool, set the [`CLAUDE_CODE_DISABLE_ARTIFACT`](/docs/en/self-hosted-environments-reference#environment-variable-only-settings) environment variable to `1` on the runner.

## Block a host for WebFetch and shell commands

To keep sessions from reaching a host, keep runners under the [runner egress rule](/docs/en/self-hosted-agent-proxy-setup#apply-the-runner-egress-rule) and block the host at the proxy. Use a [request hook](/docs/en/self-hosted-agent-proxy-hooks#request-hooks), or make sure no bundle or [directly added connector or domain](/docs/en/self-hosted-agent-proxy#which-sessions-get-bundle-credentials) allows the host, including through a wildcard. Sessions reach some hosts without a bundle, such as [Anthropic hosts allowed by default](#anthropic-hosts-allowed-by-default). For GitHub, check the [limits of blocking its hosts](/docs/en/self-hosted-agent-proxy-deploy#limits-of-blocking-github-hosts-at-the-agent-proxy).

If you list a host only in `deniedDomains` in Claude Code's [sandbox settings](/docs/en/settings-reference#sandbox-network), Claude's [WebFetch tool](/docs/en/tools-reference#webfetch-tool-behavior) can still reach it when the proxy allows it. The sandbox lists apply to sandboxed shell commands. The proxy adds a host's credential to WebFetch requests too. To turn WebFetch off, add `WebFetch` to `permissions.deny` in the [managed settings that reach your sessions](/docs/en/managed-settings#where-and-when-a-policy-applies).

## Next steps

* [Set up the self-hosted Agent Proxy](/docs/en/self-hosted-agent-proxy-setup): prerequisites, the setup steps, and pointing runners at the proxy
* [Self-hosted Agent Proxy](/docs/en/self-hosted-agent-proxy): how requests flow through the proxy, where credentials come from, and its main limits
* [What the self-hosted Agent Proxy sends to Anthropic](/docs/en/self-hosted-agent-proxy-data): data flow, request checks, API calls, and GitHub traffic
* [Deploy self-hosted environments to production](/docs/en/self-hosted-environments-deploy): hardening, egress, and git for the runner fleet