# Set up the self-hosted Agent Proxy
Source: https://code.claude.com/docs/en/self-hosted-agent-proxy-setup

Set up a self-hosted Agent Proxy on a Linux VM, place its key, and point your self-hosted runners at it.

Set up a [self-hosted Agent Proxy](/docs/en/self-hosted-agent-proxy) on a Linux VM, then point your runners at it. The proxy is in public beta. Check [its limits](/docs/en/self-hosted-agent-proxy#limits-of-the-self-hosted-agent-proxy) before you set it up.

> [!NOTE]
>
> These cases are covered on other pages:
>
> * **A proxy in Kubernetes**: see [Run the Agent Proxy in a Kubernetes pod](/docs/en/self-hosted-agent-proxy-deploy#run-the-agent-proxy-in-a-kubernetes-pod)
> * **Settings and add-ons**: see the [Agent Proxy reference](/docs/en/self-hosted-agent-proxy-reference), [Credentials](/docs/en/self-hosted-agent-proxy-credentials), and [Hooks and redaction](/docs/en/self-hosted-agent-proxy-hooks)
> * **A proxy that's already running**: see [Update the Agent Proxy or replace its key](/docs/en/self-hosted-agent-proxy-troubleshooting#update-the-agent-proxy-or-replace-its-key)

Check [Before you start](#before-you-start), then work through setup in this order:

1. [Update all your environment's runners](#issue-and-place-the-agent-proxy-key) before you issue its first Agent Proxy key.
2. [Set up the proxy](#set-up-the-self-hosted-agent-proxy) on its own VM.
3. [Point runners at it](#point-runners-at-the-agent-proxy), and replace them under the [runner egress rule](#apply-the-runner-egress-rule).
4. [Check that runners use it](#check-that-runners-use-the-agent-proxy).

## What a finished setup looks like

When setup is done, each part is in this state:

| Part | Finished state |
| :- | :- |
| [Proxy](#set-up-the-self-hosted-agent-proxy) | Runs alone on its own VM or [pod](/docs/en/self-hosted-agent-proxy-deploy#run-the-agent-proxy-in-a-kubernetes-pod), as a non-root account, and passes [`doctor`](/docs/en/self-hosted-agent-proxy-troubleshooting#health-checks-for-the-agent-proxy), apart from its update-host line in a pod. Identities that sessions can use have none of the rights ruled out in [Protect the Agent Proxy VM and its disk](#protect-the-agent-proxy-vm-and-its-disk). |
| [Proxy network](#network-access-for-each-machine) | Takes connections on its listener only from your runners' network or a [TLS terminator](/docs/en/self-hosted-agent-proxy-reference#tls-terminators-in-front-of-a-self-hosted-agent-proxy) in front of it. Reaches the Anthropic API and the hosts that your sessions call, but not the [internal ranges you block](/docs/en/self-hosted-agent-proxy-reference#plan-the-agent-proxy%E2%80%99s-network). |
| [Key and CAs](#set-up-the-self-hosted-agent-proxy) | The Agent Proxy key is only where the proxy reads it, and only the proxy uses the certificate authorities (CAs) you created for it |
| [Claude Tag bundles](#hosts-that-sessions-reach-through-the-agent-proxy) | Apply to your runners' sessions and allow the hosts they need, with a credential where a host needs a sign-in |
| [Runners](#runner-requirements-behind-the-agent-proxy) | Have the proxy's address, [trust its CAs](#trust-the-cas-of-a-self-hosted-agent-proxy), run as a non-root user, and reach only what the [egress rule](#apply-the-runner-egress-rule) allows. Their cloud identity and Kubernetes service account have none of the rights ruled out in [Protect the Agent Proxy VM and its disk](#protect-the-agent-proxy-vm-and-its-disk). |
| [Sessions](#check-that-runners-use-the-agent-proxy) | Reach allowed hosts through the proxy, and don't start while the proxy is stopped, unless the runner sets `SELF_HOSTED_RUNNER_SKIP_AGENT_PROXY_CHECK=1` |

> [!TIP]
>
> The [Claude Code CLI](/docs/en/quickstart) can read these pages and help you through the steps. Enter the Agent Proxy key and any passwords yourself, in your own terminal, and review each change before it runs. Your [permission mode](/docs/en/permission-modes) decides which commands run without asking.

## Before you start

Check that you have what setup needs, and open the network paths each machine uses.

### What setup needs

Have these ready before you set up the proxy:

* Permission to manage your whole organization, to issue the [Agent Proxy key](/docs/en/self-hosted-agent-proxy-data#secrets-and-data-in-each-part-of-a-proxy-setup) at [**Organization settings > Cloud environments**](https://claude.ai/admin-settings/cloud-environments)
* A [self-hosted environment](/docs/en/self-hosted-environments-quickstart). For a new one, start its runners after the proxy. If your environment already has running runners, plan to replace them twice: [before you issue the first key](#issue-and-place-the-agent-proxy-key), and when you [switch runners to the egress rule](#switch-runners-to-the-egress-rule). Each replacement interrupts their sessions, which can [lose unpushed work](/docs/en/self-hosted-environments-deploy#resumed-sessions-lose-unpushed-work).
* [Claude Tag](https://claude.com/docs/claude-tag/admins/setup-overview), set up and turned on so that the **Bundles** tab appears, and an Owner or a [Claude Tag admin](https://claude.com/docs/claude-tag/concepts/glossary#claude-tag-admin) to save bundles
* A Linux VM on an x86-64 or 64-bit Arm CPU, separate from your runners. For Kubernetes, see [the pod steps](/docs/en/self-hosted-agent-proxy-deploy#run-the-agent-proxy-in-a-kubernetes-pod).
* The values the steps use: the proxy's address and port, your runners' address range, the network you connect from, and each host, port, and private CA that sessions call.

### Network access for each machine

Set inbound and outbound rules for the proxy, its runners, and any [orchestrator](/docs/en/self-hosted-environments-configuration#on-demand-runners), on VMs or in pods.

This diagram numbers the paths to allow and marks the paths to block:

![Diagram of network rules for runners, the Agent Proxy, the orchestrator, and monitoring. Numbered arrows 1 through 6 are allowed paths, described in the table that follows. Red dashed arrows marked X are blocked: anything else to runners or the proxy, and runners to everything but the proxy, including the Anthropic API except for runners that register directly or during a proxy rollback. The proxy's outbound access is open, except internal ranges sessions don't need. SSH to VMs isn't shown.](https://mintcdn.com/claude-code/YB7cfQ3GGHWloF2k/images/self-hosted-agent-proxy-network-rules.svg?fit=max\&auto=format\&n=YB7cfQ3GGHWloF2k\&q=85\&s=e4327ae066bce9cc303f280560bb26f2)

The following table shows what to allow and block on each machine, with numbers that match the diagram's arrows:

| Machine | Direction | Allow | Block |
| :- | :- | :- | :- |
| Runner | Outbound | **1**: the proxy only, which carries the runner's Anthropic API calls. For exceptions and when to limit egress, see [the egress rule](#apply-the-runner-egress-rule). | The internet, internal hosts, DNS, and cloud metadata, for the runner's user or pod. Also the Anthropic API, except for runners that [register directly](/docs/en/self-hosted-agent-proxy-deploy#register-a-runner-directly-with-anthropic) or during a proxy rollback. |
| Runner | Inbound | **6**: the [health port](/docs/en/self-hosted-environments-reference#health-endpoint), 8080 unless you set `--health-port`, from probes and monitoring. Also port 9464 from monitoring that scrapes [session metrics](/docs/en/self-hosted-environments-reference#pass-through-session-child-metrics) at capacity 1. On a VM, SSH if you need it, only from the network you connect from. | Other inbound traffic. For pods, see [the example policy](#apply-the-runner-egress-rule). |
| Proxy | Inbound | **1**: the listener, on the port you set, 8443 in the examples, only from your runners' network or a [TLS terminator](/docs/en/self-hosted-agent-proxy-reference#tls-terminators-in-front-of-a-self-hosted-agent-proxy) in front of it. **6**: optionally, the [health listener](/docs/en/self-hosted-agent-proxy-reference#ports-health-checks-and-network) on port 8081, only from your monitoring, probes, and load balancer health checks. On a VM, SSH, only from the network you connect from. | All other inbound traffic, over IPv4 and IPv6 |
| Proxy | Outbound | Every destination you don't block. With an allowlist, keep these paths. **2**: every host and port your sessions call, including [Anthropic hosts allowed by default](/docs/en/self-hosted-agent-proxy-reference#anthropic-hosts-allowed-by-default). **3**: DNS, the machine's OS update mirrors, `claude.ai`, `downloads.claude.ai`, and any [cloud services](/docs/en/self-hosted-agent-proxy-reference#cloud-services-and-refused-address-ranges) it uses. **4**: the Anthropic API on port 443. | [Internal ranges sessions don't need](/docs/en/self-hosted-agent-proxy-reference#plan-the-agent-proxy%E2%80%99s-network) |
| [Orchestrator](/docs/en/self-hosted-environments-configuration#on-demand-runners), for on-demand runners | Outbound | **5**: the Anthropic API on port 443. Also DNS, and what your platform needs to start runners. | Other destinations, if you limit its egress |
| Orchestrator | Inbound | **6**: its health port, 8080 unless you set `--health-port`, from probes and monitoring | Other inbound traffic |

With [IP allowlisting](/docs/en/self-hosted-environments-deploy#harden-your-deployment) on, add the proxy's outbound address to the IP allowlist. To reach the proxy's health listener from monitoring or probes, set the `SELF_HOSTED_AGENT_PROXY_HEALTH_ADDR` environment variable to `:8081` in the [example unit](#write-the-agent-proxy-service).

Make sure no device between the proxy and the Anthropic API removes headers or query parameters, on the direct route or through a corporate egress proxy.

#### Limit inbound access to the Agent Proxy VM

If your cloud has a network firewall or security groups, set the proxy's inbound rules there. Check that no [broad internal rule](/docs/en/self-hosted-agent-proxy-troubleshooting#what-often-goes-wrong-with-an-agent-proxy) opens the listener. For a pod, see [the pod's network access](/docs/en/self-hosted-agent-proxy-deploy#network-access-for-the-agent-proxy-pod).

On a VM without a network firewall or security groups, apply the same rules with a host firewall such as nftables. Also allow loopback, replies to outbound connections, and IPv6 neighbor discovery. Load it before the proxy starts, and make sure a reload of the firewall service keeps the rules. Test a new SSH connection before you close the current one.

#### Allow outbound access from the Agent Proxy VM

If you use an outbound allowlist for the proxy's VM, include each of the [proxy's outbound paths](#network-access-for-each-machine). For the Anthropic API, which needs a direct route, use its [inbound addresses](https://platform.claude.com/docs/en/api/ip-addresses#inbound-ip-addresses). For `claude.ai` and `downloads.claude.ai`, which install and update the proxy's Claude Code, use a firewall that matches host names.

## Set up the self-hosted Agent Proxy

Follow these steps in order on the proxy's VM, such as over SSH, with your own platform's tools. Where a step says your own terminal, type the command yourself, outside any Claude Code session.

### Prepare the Agent Proxy VM

Run the proxy alone on its VM, away from your runners and sessions. Choose a fixed address for runners to connect to, because their [egress rule](#apply-the-runner-egress-rule) and hosts entries name it. Allow SSH only from the network you connect from. Give the VM no cloud identity, or one of its own that has only what the proxy needs, not the cloud's default account.

### Protect the Agent Proxy VM and its disk

Protect the VM, whose disk contains the proxy's keys and any stored secrets. Protect runner and [orchestrator](/docs/en/self-hosted-environments-configuration#on-demand-runners) disks too, because they can contain the [environment secret](/docs/en/self-hosted-environments#key-concepts) or other sessions' code and transcripts.

> [!WARNING]
>
> Limit the rights of identities that sessions can use, including the runners' identity, the [proxy's cloud identity](/docs/en/self-hosted-agent-proxy-credentials#cloud-identity-for-the-self-hosted-agent-proxy), and credentials in [bundles](https://claude.com/docs/claude-tag/concepts/glossary#bundle) or the [secrets file](/docs/en/self-hosted-agent-proxy-credentials#secrets-file-entries).
>
> Make sure these identities give sessions no route to the machines, disks, snapshots, VM images, or secrets of the proxy, other runners, or the orchestrator. For example, rule out these rights:
>
> * **Cloud projects or accounts that host the proxy, a runner, or the orchestrator**: creating, changing, or deleting VMs, apart from a runner deleting its own VM. Also rule out running commands on VMs, deploying code, and reading or copying disks, snapshots, or VM images.
> * **Kubernetes clusters that host any of them**: reading Secrets, exec into pods, or creating, changing, or deleting resources, in any namespace, and cluster-wide roles.
> * **Secret managers**: reading the secrets that the proxy, runners, or the orchestrator use, apart from the proxy reading its own and each runner reading [the secret it starts with](#limit-runner-privileges-secrets-and-host-access).
> * **Identities and grants**: running workloads as, assuming, impersonating, or creating credentials for the identities that the proxy's VM or the orchestrator uses. Also rule out granting anyone these rights, or any role or permission in those projects, accounts, clusters, and secret managers.
>
> Give the orchestrator an identity that sessions can't use. If a runner's start script [deletes its VM](/docs/en/self-hosted-environments-configuration#make-on-demand-runners-exit-when-idle), let each runner delete only its own VM. If your cloud can't enforce that, delete finished VMs from outside the runner.
>
> Before you let sessions use the proxy's cloud identity, keep [secret stores and other risky hosts](/docs/en/self-hosted-agent-proxy-credentials#hosts-to-keep-out-of-a-cloud-identity-entry) out of its secrets file entry. Also turn on [best-effort blocks on dangerous cloud calls](/docs/en/self-hosted-agent-proxy-credentials#block-dangerous-cloud-calls-from-the-proxy%E2%80%99s-identity) with the `SELF_HOSTED_AGENT_PROXY_BLOCK_DANGEROUS_CLOUD_CALLS` environment variable.

### Create the Agent Proxy account and install its Claude Code

Before you run a `sudo -u agent-proxy` command, check that `sudo -l` on the VM lists `use_pty`, and add `Defaults use_pty` with `visudo` if it doesn't.

To give the proxy an account and a Claude Code install of its own, follow these steps:

**1. Create the account**

Create a non-root account named `agent-proxy`, without `sudo` or a group that gives root. Give it a primary group of the same name that contains that account alone, and a home folder of mode 700.

**2. Install Claude Code for the account**

[Install Claude Code](/docs/en/setup#install-claude-code) v2.1.352 or later for that account alone, with the native installer. Use it only for the proxy.

**3. Turn off automatic updates**

Leave `CLAUDE_CODE_DISABLE_NONESSENTIAL_TRAFFIC` unset for that account, and turn off automatic updates in its `~/.claude/settings.json`:

```json theme={null}
{
  "env": {
    "DISABLE_AUTOUPDATER": "1"
  }
}
```

**example commands for the proxy's account**

Run these on a Debian or Ubuntu VM, from your own login. They use `/var/lib/agent-proxy` as the account's home folder.

1. Create the account, with its own group and no login shell:

   ```bash theme={null}
   sudo useradd --system --user-group --create-home --home-dir /var/lib/agent-proxy --shell /usr/sbin/nologin agent-proxy
   ```

2. Close its home folder to other accounts:

   ```bash theme={null}
   sudo chmod 700 /var/lib/agent-proxy
   ```

3. Install Claude Code as that account. The installer uses the `latest` channel by default:

   ```bash theme={null}
   sudo -u agent-proxy -H bash -c 'curl -fsSL https://claude.ai/install.sh | bash'
   ```

In later commands, the account's `claude` is `/var/lib/agent-proxy/.local/bin/claude`.

### Make the Agent Proxy CAs and listener certificate

The proxy needs an interception certificate authority (CA) and a serving CA. Create new CAs that only the proxy uses, not your corporate root or intermediate CA.

Save the following CA script as a file. Set `PROXY_SAN` to the address that runners connect to, as `DNS:<host>` or `IP:<address>`. Then run the file as root with `bash`.

The script makes both CAs and the listener certificate, each valid for five years:

```bash title="CA script" expandable theme={null}
#!/bin/bash
set -euo pipefail
umask 077
PROXY_SAN='DNS:<proxy-host>'
DEST=/etc/agent-proxy
OWNER=agent-proxy
WORK=$(mktemp -d)
trap 'status=$?; rm -rf "$WORK"; [ "$status" = 0 ] && echo OK || echo FAIL' EXIT
case $PROXY_SAN in *'<'*) echo 'Set PROXY_SAN first' >&2; exit 1 ;; esac
if [ -e "$DEST/interception-ca.pem" ] || [ -e "$DEST/tls.crt" ]; then
  echo "$DEST already holds certificates" >&2; exit 1
fi
case $DEST in /*) ;; *) echo 'Set DEST to a full path' >&2; exit 1 ;; esac
GROUP=$(id -gn "$OWNER")
[ -d "$DEST" ] || install -d -m 755 "$DEST"
if [ ! -O "$DEST" ] || [ -n "$(find "$DEST" -prune \( -perm -020 -o -perm -002 \))" ]; then
  echo "Another account owns or can write $DEST" >&2; exit 1
fi
[ -w "$DEST" ]
cd "$WORK"

printf '%s\n' '[req]' 'distinguished_name=dn' '[dn]' '[ca]' 'basicConstraints=critical,CA:TRUE' \
  'keyUsage=critical,keyCertSign,cRLSign' 'subjectKeyIdentifier=hash' > ca-conf
for ca in interception-ca serving-ca; do
  openssl req -x509 -config ca-conf -extensions ca -newkey rsa:3072 -nodes -days 1825 \
    -subj "/CN=Agent proxy $ca $(date -u +%Y%m%d%H%M%S)" -keyout "${ca}-key" -out "${ca}.crt"
done
cat interception-ca-key interception-ca.crt > interception-ca.pem

openssl req -new -config ca-conf -newkey rsa:2048 -nodes -subj "/CN=agent proxy" \
  -keyout tls.key -out tls-request
printf '%s\n' "subjectAltName=$PROXY_SAN" 'extendedKeyUsage=serverAuth' \
  'authorityKeyIdentifier=keyid' > tls-ext
openssl x509 -req -in tls-request -CA serving-ca.crt -CAkey serving-ca-key \
  -set_serial "0x$(openssl rand -hex 16)" -days 1825 -extfile tls-ext -out tls.crt
openssl verify -CAfile serving-ca.crt -purpose sslserver tls.crt
if grep -l 'PRIVATE KEY' ./*.crt; then exit 1; fi

install -m 644 interception-ca.crt serving-ca.crt "$DEST"
install -m 600 -o "$OWNER" -g "$GROUP" tls.key interception-ca.pem "$DEST"
install -m 644 tls.crt "$DEST"
```

The script ends with `OK` when the certificate verifies and the files are in place. `interception-ca.pem` and `tls.key` stay on the VM. No file you copy off the VM may contain `PRIVATE KEY`.

To renew the certificate or change its address, [replace the serving CA](/docs/en/self-hosted-agent-proxy-troubleshooting#replace-the-serving-ca-of-the-agent-proxy).

### Write the Agent Proxy service

Make sure that nothing but root and the proxy's account can change the proxy's program, settings, and [request hooks](/docs/en/self-hosted-agent-proxy-hooks#request-hooks).

Save this systemd unit as `/etc/systemd/system/agent-proxy.service`. Replace the placeholder in `ExecStart` with the full path of the proxy account's `claude`, and change the paths or port if yours differ.

```ini title="agent-proxy unit" expandable theme={null}
[Unit]
Description=Claude agent proxy
Wants=network-online.target
After=network-online.target

[Service]
Type=simple
User=agent-proxy
Group=agent-proxy
ExecStart=<the proxy account's claude> self-hosted-agent-proxy run
Environment=SELF_HOSTED_AGENT_PROXY_KEY_FILE=/etc/agent-proxy/agent-proxy-key
Environment=SELF_HOSTED_AGENT_PROXY_CA_FILE=/etc/agent-proxy/interception-ca.pem
Environment=SELF_HOSTED_AGENT_PROXY_TLS_CERT_FILE=/etc/agent-proxy/tls.crt
Environment=SELF_HOSTED_AGENT_PROXY_TLS_KEY_FILE=/etc/agent-proxy/tls.key
Environment=SELF_HOSTED_AGENT_PROXY_LISTEN_ADDR=:8443
Environment=SELF_HOSTED_AGENT_PROXY_HEALTH_ADDR=127.0.0.1:8081
NoNewPrivileges=yes
KillMode=mixed
OOMPolicy=continue
TimeoutStopSec=30
Restart=on-failure
RestartSec=5
RestartPreventExitStatus=78

[Install]
WantedBy=multi-user.target
```

For an egress proxy, a request hook, or a port below 1024, see [Run the Agent Proxy as a service](/docs/en/self-hosted-agent-proxy-reference#run-the-agent-proxy-as-a-service).

### Issue and place the Agent Proxy key

Issue the Agent Proxy key on claude.ai, and write it to a file on the proxy's VM.

> [!WARNING]
>
> Before you issue your self-hosted environment's first Agent Proxy key, update all its runners to Claude Code v2.1.352 or later, including runners that won't use the proxy. Once the environment has a key, new sessions on a runner that started with an outdated Claude Code can fail with `Required update to continue`. Running sessions can fail too.
>
> Replacing or stopping a runner interrupts its sessions, which can [lose unpushed work](/docs/en/self-hosted-environments-deploy#resumed-sessions-lose-unpushed-work). To update the runners, follow these steps:
>
> 1. [Prepare your runners for the update](/docs/en/self-hosted-environments-deploy#check-setup-before-update).
> 2. [Update Claude Code](/docs/en/self-hosted-environments-deploy#pin-the-version).
> 3. Replace each running runner, or stop it if it's an [on-demand runner](/docs/en/self-hosted-environments-configuration#on-demand-runners).

Confirm the destination VM and the key file's path before you issue the key. You write the key from your own terminal directly into that file, which only the proxy's account can read. Keep the key only in that file:

* Type or paste it only into a prompt that reads it without echo, not on a command line or in chat.
* Don't send it with a cloud run-command service or `tee`, or type it into a `sudo` or SSH password prompt.
* Don't turn on `set -x` or any other tracing in the shell or script that reads the key.

Prepare the file and the script first, then issue the key:

**1. Create the key file**

To replace a key, skip this step, because the command empties a file that already exists.

On the VM, create an empty key file at the path that the unit names:

```bash theme={null}
sudo install -m 600 -o agent-proxy -g agent-proxy /dev/null /etc/agent-proxy/agent-proxy-key
```

**2. Save the key script**

On the VM, save this script as `/usr/local/sbin/save-agent-proxy-key`, owned by root at mode 755:

```bash theme={null}
#!/bin/bash
set -eu
KEY_FILE=/etc/agent-proxy/agent-proxy-key
[ -t 0 ] || { echo 'Run this in a terminal' >&2; exit 1; }
[ -f "$KEY_FILE" ] && [ -w "$KEY_FILE" ] || { echo "Can't write $KEY_FILE" >&2; exit 1; }
read -rs -p 'Agent proxy key: ' KEY
echo
[ -n "$KEY" ] || { echo 'No key entered' >&2; exit 1; }
printf '%s' "$KEY" > "$KEY_FILE"
echo Saved
```

**3. Start the key script**

If `sudo -l` lists `log_input`, `log_ttyin`, or `LOG_INPUT`, `sudo` can record the key. In that case, sign in as root without `sudo`, and replace `sudo -u agent-proxy` with `runuser --pty -u agent-proxy --`.

In your own terminal on the VM, start the script as the proxy's account, and wait for `Agent proxy key:` before you issue the key:

```bash theme={null}
sudo -u agent-proxy bash /usr/local/sbin/save-agent-proxy-key
```

**4. Issue the key**

Go to [**Organization settings > Cloud environments**](https://claude.ai/admin-settings/cloud-environments), open your self-hosted environment, and on its **Configuration** tab, under **Agent proxy keys**, click **Issue agent proxy key**. Give the key a label and a lifetime, and [replace it](/docs/en/self-hosted-agent-proxy-troubleshooting#replace-the-agent-proxy-key) before it expires.

**5. Enter the key**

The key appears only once. Enter it right away, while the script waits for the key, and skip the dialog's next steps. The script prints `Saved`. Don't print the key file.

### Download the Agent Proxy

Behind an egress proxy, first set [the egress proxy settings](/docs/en/self-hosted-agent-proxy-troubleshooting#health-checks-for-the-agent-proxy).

In your own terminal on the VM, download the proxy as the proxy's account, with the full path of its `claude` and the key file's path:

```bash theme={null}
sudo -u agent-proxy -H /var/lib/agent-proxy/.local/bin/claude self-hosted-agent-proxy download --key-file /etc/agent-proxy/agent-proxy-key
```

It prints the license and beta notices, then downloads the proxy version that this Claude Code pins.

### Start and check the Agent Proxy

Enable and start the `agent-proxy` unit, then run these checks:

* **Ready**: on the VM, `curl http://127.0.0.1:8081/readyz` answers 200 within about 30 seconds.
* **`doctor` passes**: run `claude self-hosted-agent-proxy doctor --key-file <path>` as the proxy's account, with the full path of that account's `claude`.
* **The listener**: from the runners' network, the listener certificate verifies with `serving-ca.crt` alone. From a machine outside the runners' address range, the connection fails.
* **Hosts that your sessions call**: each host answers the VM with an HTTP status and no TLS error. For a host with a private CA, [trust that CA](/docs/en/self-hosted-agent-proxy-reference#certificates-the-agent-proxy-trusts) on the VM.

If a check fails, see [If Agent Proxy setup fails](/docs/en/self-hosted-agent-proxy-troubleshooting#if-agent-proxy-setup-fails). With an outbound allowlist, close any egress you opened only for setup. Note when the key and certificates expire.

**example commands for the listener checks**

1. On a machine in the runners' network, with a copy of `serving-ca.crt`, verify the listener. It prints `Verification: OK`. For an IP address, use `-verify_ip` in place of `-verify_hostname`:

   ```bash theme={null}
   timeout 10 openssl s_client -connect <proxy-host>:8443 -CAfile serving-ca.crt -verify_hostname <proxy-host> -verify_return_error -brief </dev/null
   ```

2. On a machine in the proxy's private network but outside the runners' range, connect by IP address. It fails with curl error `(28)` or `(7)`. A certificate error, `(60)`, means the connection got through. Repeat for the VM's IPv6 address, in brackets:

   ```bash theme={null}
   curl --noproxy '*' -sS --connect-timeout 5 https://<proxy-ip>:8443
   ```

## Point runners at the Agent Proxy

Move existing runners onto the proxy only when you [switch runners to the egress rule](#switch-runners-to-the-egress-rule). Before then, prepare a runner image that [trusts the proxy's CAs](#trust-the-cas-of-a-self-hosted-agent-proxy), and the settings in [Runner requirements behind the Agent Proxy](#runner-requirements-behind-the-agent-proxy). Before sessions send traffic, review [what Anthropic receives and how to limit it](/docs/en/self-hosted-agent-proxy-data#limit-what-anthropic-receives-from-the-agent-proxy).

Review the [paths around the proxy](/docs/en/self-hosted-agent-proxy-deploy#paths-a-session-keeps-around-the-agent-proxy) that sessions keep, and the [git and GitHub limits](/docs/en/self-hosted-agent-proxy-deploy#git-and-github-limits-behind-a-self-hosted-agent-proxy).

### Plan runner registration and hardening

First, check whether your runners need to [register directly](/docs/en/self-hosted-agent-proxy-deploy#register-a-runner-directly-with-anthropic), such as for a [wrapper script](/docs/en/self-hosted-environments-configuration#wrapper-scripts) that runs `decode-token`. Use [on-demand runners](/docs/en/self-hosted-environments-configuration#on-demand-runners) behind the proxy, and start each on a different host from the orchestrator that starts them, so the [environment secret](/docs/en/self-hosted-environments#key-concepts) stays off them. Follow [Harden your deployment](/docs/en/self-hosted-environments-deploy#harden-your-deployment) too.

### Hosts that sessions reach through the Agent Proxy

In a [Claude Tag bundle](https://claude.com/docs/claude-tag/concepts/glossary#bundle) that applies to your runners' sessions, allow each host they need, other than the Anthropic API's host and [Anthropic hosts allowed by default](/docs/en/self-hosted-agent-proxy-reference#anthropic-hosts-allowed-by-default). Add a credential for a host that needs a sign-in, and a [**Domain**](https://claude.com/docs/claude-tag/admins/add-connections#add-a-domain) entry for one that doesn't. To keep a credential's value on the proxy's side, [use a secret reference](/docs/en/self-hosted-agent-proxy-credentials#use-a-secret-reference).

Allow each git host that a runner without [Anthropic-managed git](/docs/en/self-hosted-environments-deploy#use-the-anthropic-git-proxy) clones from over HTTPS. A new domain entry is **Read-only** until you [change its methods](https://claude.com/docs/claude-tag/admins/add-connections#add-a-domain), and `git clone` needs `POST`. Allow only the methods that sessions need.

When you add a credential or rely on an existing bundle, limit which hosts and sessions it covers:

* **Keep it narrow**: give the [custom connector](https://claude.com/docs/claude-tag/admins/connections/custom) only the **Allowed websites** entries and path prefixes it needs, without the Anthropic API's host. Keep each credential short-lived.
* **Check where the bundle applies**: look at the bundle's [**Everywhere** switch](/docs/en/self-hosted-agent-proxy#which-sessions-get-bundle-credentials). With it on, the bundle reaches sessions started at claude.ai/code. It also reaches cloud sessions in Anthropic-hosted environments, where your request hook doesn't run.
* **Check broad domains**: the proxy [connects to private address ranges](/docs/en/self-hosted-agent-proxy-reference#cloud-services-and-refused-address-ranges), so list specific hosts instead of `*` or a broad wildcard.
* **Don't rely on method and path limits alone**: a host that honors overrides, such as an `X-HTTP-Method-Override` header or a `_method` parameter, or that ignores letter case or `;` parameters, can accept requests that your bundle doesn't allow. Limit each credential's permissions at the service, and allow only the paths that sessions need instead of blocking part of a prefix.
  * **Override headers**: for sessions through the self-hosted Agent Proxy, also [strip override headers](/docs/en/self-hosted-agent-proxy-hooks#methods-hosts-and-paths-a-hook-matches).

#### Limit BigQuery jobs that use a service account key

For BigQuery jobs and queries with a Google Cloud service account key, a path prefix such as `/bigquery/v2/projects/<project>/` checks only the project in the URL. The request body names the tables and buckets the job reads and writes, and path limits don't check the body.

A session's job can read any table or bucket that the key's service account can read. It can also write to any dataset or bucket that grants the account write access, including one in another organization.

Limit what jobs and queries can reach in these ways:

* **Reads and writes**: grant the service account access per dataset and per bucket, with write access only where sessions must write.
* **Exports and writes outside your projects**: use [VPC Service Controls](https://docs.cloud.google.com/bigquery/docs/vpc-sc) to limit where data can go, because read-only roles such as BigQuery Data Viewer still allow exports.
* **Jobs and queries**: if sessions don't need them, don't grant the account BigQuery Job User or another role that can create jobs.

### Trust the CAs of a self-hosted Agent Proxy

The runner and its sessions, git included, need to trust the interception CA and the serving CA, including for calls to `api.anthropic.com`. Behind a [TLS terminator](/docs/en/self-hosted-agent-proxy-reference#tls-terminators-in-front-of-a-self-hosted-agent-proxy), the CA that signs its certificate replaces the serving CA.

On each runner, add the CAs to the system CA bundle and point programs at them:

* Add both CA certificates, `interception-ca.crt` and `serving-ca.crt`, to the system CA bundle, with one certificate in each file. Check that the fingerprints of the CAs that the [CA script](#make-the-agent-proxy-cas-and-listener-certificate) made match the ones on the proxy's machine. For a TLS terminator's CA, compare with the fingerprint from that CA's owner.
* For programs other than git, such as Claude Code, set `NODE_EXTRA_CA_CERTS` to a file that contains the proxy's CA certificates.
* For those programs, also set `SSL_CERT_FILE` and `REQUESTS_CA_BUNDLE` to the whole system CA bundle with the proxy's CA certificates added.

#### Add the Agent Proxy CAs to the runner image

Put both CA certificates, `interception-ca.crt` and `serving-ca.crt`, next to the Dockerfile from [Build the runner image](/docs/en/self-hosted-environments-deploy#build-the-runner-image). For a proxy on a VM, the CA script put them in `/etc/agent-proxy`. Copy only these two `.crt` files from that folder.

To trust the CAs, add these lines to the Dockerfile before `ENTRYPOINT` and any `USER` line:

```dockerfile theme={null}
COPY interception-ca.crt serving-ca.crt /usr/local/share/ca-certificates/agent-proxy/
RUN cd /usr/local/share/ca-certificates/agent-proxy \
 && ! grep -q 'PRIVATE KEY' ./*.crt \
 && (for f in ./*.crt; do [ "$(grep -o -- '-----BEGIN' "$f" | wc -l)" = 1 ] || exit 1; done) \
 && chmod 755 . && chmod 644 ./*.crt \
 && update-ca-certificates \
 && cat ./*.crt > /etc/ssl/agent-proxy-cas.pem \
 && chmod 644 /etc/ssl/agent-proxy-cas.pem
ENV NODE_EXTRA_CA_CERTS=/etc/ssl/agent-proxy-cas.pem \
    SSL_CERT_FILE=/etc/ssl/certs/ca-certificates.crt \
    REQUESTS_CA_BUNDLE=/etc/ssl/certs/ca-certificates.crt
```

The build fails if a file contains a private key or more than one certificate. For a CA chain, save each certificate in its own `.crt` file and add it to the `COPY` line. To add a new CA beside the old one, add it to the `COPY` line under another name, such as `serving-ca-new.crt`. After you change the CAs, replace running runners.

If the runner sets `GIT_SSL_CAINFO` or `http.sslCAInfo`, add the interception CA to the file it names too.

#### Check the Agent Proxy CAs in the runner image

To compare the fingerprints of the proxy's CAs, run this command for each CA file on the proxy's machine and in a container from the runner image:

```bash theme={null}
openssl x509 -noout -fingerprint -sha256 -in interception-ca.crt
```

### Runner requirements behind the Agent Proxy

Give each runner the proxy's address, a direct path to it, and current software:

* [Allow the hosts](#hosts-that-sessions-reach-through-the-agent-proxy) before you give runners the address. Then set `https://<proxy-host>:8443` with the [`--agent-proxy-url`](/docs/en/self-hosted-environments-reference#runner-cli-flags) flag on each runner and orchestrator. With an orchestrator, your [`spawn-runner` hook](/docs/en/self-hosted-environments-configuration#the-spawn-runner-hook) must set the address on each runner it starts.
* Don't route runners to the proxy through a corporate egress proxy. Under the [egress rule](#apply-the-runner-egress-rule), leave `HTTPS_PROXY` unset on runners.
* Use Claude Code v2.1.352 or later, in wrapper scripts and [lifecycle hooks](/docs/en/self-hosted-environments-configuration#lifecycle-hooks) too. A `claude` that doesn't support the Agent Proxy ignores the proxy's address in its environment variables without an error, and its sessions can connect directly.
* Have any wrapper script or lifecycle hook that starts `claude` pass through the environment variables that the runner gives it. Otherwise, the runner's sessions can connect directly with no error.
* Install git 2.31 or later. For [Anthropic-managed git](/docs/en/self-hosted-agent-proxy-data#github-traffic-the-proxy-relays), see [its requirements](/docs/en/self-hosted-environments-deploy#turn-the-anthropic-git-proxy-on).

You can set the `SELF_HOSTED_RUNNER_AGENT_PROXY_URL` environment variable instead of the flag, and a `spawn-runner` hook receives the address in it. When the address is set, the runner's log at startup says `Every session on this runner goes through the agent proxy at` and the address.

Unless a [`checkout` hook](/docs/en/self-hosted-environments-configuration#checkout) prepares the repository, a runner without Anthropic-managed git sends its HTTPS clones through the proxy without the machine's own git sign-in. If the git host needs a sign-in, add a credential for it in a [bundle](#hosts-that-sessions-reach-through-the-agent-proxy). On a runner without Anthropic-managed git, a `checkout` hook's own clone [skips the proxy](/docs/en/self-hosted-agent-proxy-deploy#runner-traffic-that-skips-the-agent-proxy), so the [egress rule](#apply-the-runner-egress-rule) blocks it.

#### Limit runner privileges, secrets, and host access

A session runs as the runner's user, so make each runner meet these requirements too:

* Keep sign-ins you don't want sent through the proxy, such as a `.netrc` entry, off the runner image.
* Run the runner as a non-root user with no capabilities and no way to gain privileges. The [example image](/docs/en/self-hosted-environments-deploy#build-the-runner-image) runs as root, so add a user to it.
* Never put the [secret a runner starts with](/docs/en/self-hosted-environments-configuration#the-spawn-runner-hook) in a command's arguments, encoded or not.
* Don't grant the runners' cloud identity or Kubernetes service account any right ruled out in [Protect the Agent Proxy VM and its disk](#protect-the-agent-proxy-vm-and-its-disk).

If sessions need a host's sign-in, save it as a [bundle credential](#hosts-that-sessions-reach-through-the-agent-proxy) instead. For when the proxy forwards or removes a session's `Authorization` header, see [Where a session's Authorization header goes](/docs/en/self-hosted-agent-proxy-data#where-a-session%E2%80%99s-authorization-header-goes).

**how to run the runner as a non-root user**

The runner's user needs a home folder and a `--base-dir` it can write, and no `sudo` rights or extra groups.

> [tab] Linux VM
>
> On the runner's VM, create the user:
>
> ```bash theme={null}
> sudo useradd --create-home --user-group --shell /usr/sbin/nologin claude
> ```
>
> On the VM, create the base folder:
>
> ```bash theme={null}
> sudo install -d -o claude -g claude /workspace
> ```
>
> Start the runner with the [example runner unit](#set-up-the-runner-unit-on-a-linux-vm).

> [tab] Kubernetes
>
> In the runner's Dockerfile, add these lines after the [CA lines](#add-the-agent-proxy-cas-to-the-runner-image) and before `ENTRYPOINT`, and don't install `sudo`:
>
> ```dockerfile theme={null}
> RUN useradd --create-home --uid 1000 --user-group claude \
>  && install -d -o claude -g claude /workspace
> USER 1000:1000
> ```
>
> Add these settings to the pod template in the [Kubernetes recipe](/docs/en/self-hosted-environments-deploy#kubernetes) or your `spawn-runner` hook's Job:
>
> ```yaml theme={null}
> spec:
>   automountServiceAccountToken: false
>   securityContext:
>     runAsNonRoot: true
>     runAsUser: 1000
>     runAsGroup: 1000
>     fsGroup: 1000
>     seccompProfile:
>       type: RuntimeDefault
>   containers:
>     - name: runner
>       securityContext:
>         allowPrivilegeEscalation: false
>         capabilities:
>           drop: ["ALL"]
> ```
>
> In a Job, also set `backoffLimit: 0` and `restartPolicy: Never`, so Kubernetes doesn't start a runner again with the same secret.

With Docker, start the container with `--cap-drop ALL --security-opt no-new-privileges`.

**how to pass the secret a runner starts with**

Pass the secret as a file, and give the runner its path with `--environment-secret-file`. A file path in arguments is fine. For a fixed fleet, store the environment secret as the [Kubernetes recipe](/docs/en/self-hosted-environments-deploy#kubernetes) shows. For on-demand runners, the orchestrator deletes the file in `CLAUDE_RUNNER_WORK_ORDER_FILE` when your `spawn-runner` hook exits, so copy it before the hook exits.

In Kubernetes, give the orchestrator's account `create` on `secrets`, and `create` and `get` on `jobs`, in the runners' namespace. The RoleBinding there names the account in the orchestrator's own namespace. Keep the proxy's Secrets out of the runners' namespace.

An account that can create Jobs can start any pod in that namespace, so enforce the `restricted` Pod Security Standard there. First give the runner's pod template the [non-root settings](#limit-runner-privileges-secrets-and-host-access). For a proxy in the same cluster, also have an admission policy refuse pods in the runners' namespace that target the proxy's nodes. Otherwise, run the proxy on a VM or in another cluster.

From a shell with access to the cluster, enforce the standard:

```bash theme={null}
kubectl label --overwrite namespace claude-runners pod-security.kubernetes.io/enforce=restricted
```

A Job whose pod is refused still shows as created. If no runner starts, run `kubectl -n claude-runners get events --field-selector reason=FailedCreate`.

Check the shape of each value your hook writes into a manifest or command. On a failure, print a fixed message and [keep it retryable](/docs/en/self-hosted-environments-configuration#keep-transient-failures-retryable-in-a-shell-hook).

For Kubernetes, have your `spawn-runner` hook create the runner's Job, then copy the file into a Secret that the Job owns, so Kubernetes deletes both together. Set the owner before you create the Secret. Generate its manifest with `kubectl create secret generic`, `--from-file=environment-secret=<file>`, and `--dry-run=client -o json`. Add the Job to `ownerReferences`, and pipe the result to `kubectl -n claude-runners create -f -`.

For on-demand VMs, deliver the secret through your platform's secret delivery. Keep it out of the VM's user data and instance metadata.

Limit what a session can reach on each runner's host:

* Set `kernel.yama.ptrace_scope` to 1 or more on runner hosts, so a session can't trace the runner.
* Make sure no local service and no Unix socket that the runner's user can connect to forwards traffic or runs actions for it.
* Block the sessions' account or pod, not the whole machine, from the cloud metadata server.

Set `kernel.yama.ptrace_scope` on the VM or the Kubernetes node, in its image or startup configuration. If `/proc/sys/kernel/yama/ptrace_scope` doesn't exist, use a kernel that enables Yama.

**how to keep Unix sockets away from the runner's user**

On a VM, the [example runner unit](#set-up-the-runner-unit-on-a-linux-vm)'s `TemporaryFileSystem=/run:ro` and `PrivateTmp=yes` lines hide the host's sockets under `/run` and `/tmp`. Keep the user out of groups such as `docker`. In Kubernetes or Docker, don't mount a host socket or folder, such as with `hostPath`, and don't use the host's network.

On a VM, also search other folders for socket files that the runner's user can write to. Check `/proc/net/unix` for listening sockets that have a name but no file. Stop or move any such service that forwards traffic or runs actions for the runner's user.

**how to block the cloud metadata server**

On a VM, the [egress rule](#apply-the-runner-egress-rule) already refuses metadata addresses for the runner's user, over IPv4 and IPv6, and other accounts keep their access. In Kubernetes, use your cloud's control from [Harden your deployment](/docs/en/self-hosted-environments-deploy#harden-your-deployment). Credentials served from the metadata server [stop reaching sessions](/docs/en/self-hosted-environments-configuration#send-model-requests-to-bedrock-or-agent-platform).

The [egress check script](#check-the-egress-rule-from-a-throwaway-runner) tests example metadata addresses. Under a cloud control, an address can still answer, so request credentials as your cloud's documentation describes, and check that no credentials or token come back. Also check that the VM's user data doesn't contain a secret.

### Apply the runner egress rule

The runner egress rule is the outbound network rule you apply to runners. Allow egress for the runner's user only to the proxy's address on its port, with no DNS, so Anthropic API calls go through the proxy too. Give the runner a hosts entry for the proxy's host.

For runners that run directly on VMs, limit outbound traffic in these places:

* **Outside the VM**: if you have a network firewall, such as your cloud's, rely on it as the main control. Allow outbound traffic only to the proxy and the hosts that the VM's own services need, such as your secret manager. While [direct access to the Anthropic API](/docs/en/self-hosted-agent-proxy-deploy#runner-traffic-that-skips-the-agent-proxy) is open, allow the Anthropic API too.
* **On the VM**: apply the egress rule with nftables as a second layer, or as the only layer if you have no network firewall. A cloud's firewall can leave the cloud's own DNS resolver and metadata server open. Also block the `smc` and `rxrpc` kernel modules, and turn off Multipath TCP and the kernel's own DNS lookups.

Cover IPv4, IPv6, and the runner itself. Limit inbound connections to the runner as [Network access for each machine](#network-access-for-each-machine) lists. Allow loopback, but don't allow a local DNS resolver or another local service that forwards traffic. For the orchestrator, its `spawn-runner` hook, lifecycle hooks, and pushes that the runner makes with your own git credentials, plan for [traffic that skips the proxy](/docs/en/self-hosted-agent-proxy-deploy#runner-traffic-that-skips-the-agent-proxy).

**example egress rules**

> [tab] Linux VM
>
> This nftables rule is for a runner that runs directly on the VM as the user `claude`. It needs the `nftables` package, and doesn't match traffic from containers.
>
> Replace `<monitoring-range>` with the range that reads the health port, or delete that line if nothing reads the port from another machine. Change `8080` and `22` if your health or SSH port differs. For [session metrics](/docs/en/self-hosted-environments-reference#pass-through-session-child-metrics), copy the monitoring line for port `9464`.
>
> As root on the runner's VM, save the rule as `/etc/claude-runner-egress.nft`:
>
> ```text theme={null}
> table inet claude_runner
> delete table inet claude_runner
> table inet claude_runner {
>   set direct_api {
>     type ipv4_addr
>     flags interval
>   }
>   chain output {
>     type filter hook output priority filter; policy accept;
>     meta skuid "claude" jump runner
>     meta skuid != "claude" accept
>     icmpv6 type { nd-router-solicit, nd-neighbor-solicit, nd-neighbor-advert, mld-listener-report, mld2-listener-report } accept
>     fib saddr type != local drop
>     oif "lo" accept
>     meta l4proto tcp ct state established accept
>     meta l4proto { tcp, icmp, icmpv6 } ct direction reply accept
>     drop
>   }
>   chain runner {
>     fib saddr type != local drop
>     meta l4proto { tcp, udp } th dport 53 reject
>     oif "lo" tcp dport 22 reject
>     oif "lo" accept
>     ip daddr <monitoring-range> tcp sport 8080 ct direction reply accept
>     ip daddr <proxy-ip> tcp dport 8443 accept
>     ip daddr @direct_api tcp dport 443 accept
>     reject
>   }
> }
> ```
>
> The rule can break the VM's own network mounts and tunnels, such as SMB, VXLAN, and WireGuard. For each one the VM needs, add a line above the last `drop` in the `output` chain before you load the rule. For example, add `ip daddr <smb-server-ip> tcp dport 445 accept` or `ip daddr <tunnel-peer-ip> udp dport <peer-port> accept`.
>
> As root, save this unit as `/etc/systemd/system/claude-runner-egress.service`, to load the rule at boot before the runner:
>
> ```ini theme={null}
> [Unit]
> Description=Egress rule for the Claude runner
> DefaultDependencies=no
> After=local-fs.target nftables.service
> Before=network-pre.target
> Wants=network-pre.target
> PartOf=nftables.service
>
> [Service]
> Type=oneshot
> RemainAfterExit=yes
> ExecStart=/usr/sbin/nft -f /etc/claude-runner-egress.nft
> ExecReload=/usr/sbin/nft -f /etc/claude-runner-egress.nft
>
> [Install]
> WantedBy=multi-user.target
> ```
>
> If `nftables.service` is installed, even if it's inactive, add `include "/etc/claude-runner-egress.nft"` at the end of its config, such as `/etc/nftables.conf`, before you load the rule. Otherwise, a start or reload of that service leaves running runners with no rule.
>
> On the runner's VM, load the rule now and at each boot:
>
> ```bash theme={null}
> sudo systemctl enable --now claude-runner-egress
> ```
>
> On the VM, keep the `smc` and `rxrpc` kernel modules from loading:
>
> ```bash theme={null}
> printf 'install smc /bin/false\ninstall rxrpc /bin/false\n' | sudo tee /etc/modprobe.d/claude-runner.conf
> ```
>
> On the VM, turn off Multipath TCP:
>
> ```bash theme={null}
> echo 'net.mptcp.enabled = 0' | sudo tee /etc/sysctl.d/99-claude-runner-egress.conf
> ```
>
> On the VM, turn off the kernel's own DNS lookups, which stops SMB DFS links and NFS referrals from resolving host names:
>
> ```bash theme={null}
> echo 'create dns_resolver * * /bin/false' | sudo install -D -m 644 /dev/stdin /etc/request-key.d/dns_resolver.conf
> ```
>
> Put these kernel settings in the VM image, or reboot before you start the runner. The [egress check script](#check-the-egress-rule-from-a-throwaway-runner) checks that they're in place.
>
> Start the runner with the [example runner unit](#set-up-the-runner-unit-on-a-linux-vm), and keep its `RestrictAddressFamilies`, `SystemCall*`, and `TemporaryFileSystem=/run:ro` lines. If you stop or restart the rule's unit, the runner stops, so replace the VM. After you edit the rule, run `sudo systemctl reload claude-runner-egress`.
>
> The rule blocks a resolver on port 53 and allows other local listeners, so stop any that forwards traffic.
>
> To reopen direct API access, add a hosts entry for `api.anthropic.com`, and add the Anthropic API's IPv4 [inbound range](https://platform.claude.com/docs/en/api/ip-addresses#inbound-ip-addresses) on the VM:
>
> ```bash theme={null}
> sudo nft add element inet claude_runner direct_api '{ <api-range> }'
> ```
>
> A reload or reboot closes direct API access again, so for runners that register directly, add `elements = { <api-range> }` to the set in the file.
>
> To close direct API access, remove the `elements` line if you added it, and empty the set on the VM:
>
> ```bash theme={null}
> sudo nft flush set inet claude_runner direct_api
> ```

> [tab] Kubernetes
>
> This policy needs a network plugin that enforces ingress and egress policies. Make sure it enforces them over IPv6 too, including in a cluster that assigns pods only IPv4 addresses. To test that, add the node's IPv6 addresses to the [egress check script](#save-the-egress-check-script). Policies add up, so remove any other policy that allows these pods more.
>
> Replace `<monitoring-namespace>`, or delete the `ingress` list if no monitoring in the cluster reads the health port. If you scrape [session metrics](/docs/en/self-hosted-environments-reference#pass-through-session-child-metrics), add port `9464` to its `ports`.
>
> Save the policy as `runner-egress.yaml`:
>
> ```yaml theme={null}
> apiVersion: networking.k8s.io/v1
> kind: NetworkPolicy
> metadata:
>   name: claude-runner-egress
>   namespace: claude-runners
> spec:
>   podSelector:
>     matchLabels:
>       egress: agent-proxy
>   policyTypes: [Ingress, Egress]
>   ingress:
>     - from:
>         - namespaceSelector:
>             matchLabels:
>               kubernetes.io/metadata.name: <monitoring-namespace>
>       ports:
>         - port: 8080
>           protocol: TCP
>   egress:
>     - to:
>         - ipBlock:
>             cidr: <proxy-ip>/32
>       ports:
>         - port: 8443
>           protocol: TCP
> ```
>
> For a proxy pod in the same cluster, replace the `ipBlock` with a `namespaceSelector` that matches the proxy's namespace, such as `kubernetes.io/metadata.name: agent-proxy`. Set the `egress` port to the port the pod listens on. Use its Service's cluster IP only in the hosts entry.
>
> From a shell with access to the cluster, apply the policy with `kubectl apply -f runner-egress.yaml`.
>
> Add the label, DNS settings, hosts entry, and `net.ipv4.ping_group_range` sysctl to the runner's pod template:
>
> ```yaml theme={null}
> metadata:
>   labels:
>     egress: agent-proxy
> spec:
>   dnsPolicy: None
>   dnsConfig:
>     nameservers: ["127.0.0.1"]
>   hostAliases:
>     - ip: <proxy-ip>
>       hostnames: ["<proxy-host>"]
>   securityContext:
>     sysctls:
>       - name: net.ipv4.ping_group_range
>         value: "1 0"
> ```
>
> Put `sysctls` in the same pod-level `securityContext` as the [non-root settings](#limit-runner-privileges-secrets-and-host-access).
>
> Some network plugins apply a policy shortly after a pod starts, so have an init container wait until outside addresses are blocked and the proxy answers. If a pod outside the rule can't connect to `1.1.1.1` on port 443, replace that address in the init container with one it can connect to on that port.
>
> Add the init container to the pod template:
>
> ```yaml theme={null}
> spec:
>   initContainers:
>     - name: wait-for-egress-rule
>       image: <your-registry>/claude-runner:latest
>       command:
>         - timeout
>         - "60"
>         - bash
>         - -c
>         - |
>           connects() { timeout 2 bash -c 'exec 3<>"/dev/tcp/$0/$1"' "$1" "$2" 2>/dev/null; }
>           passes=0
>           until [ "$passes" -ge 3 ]; do
>             if ! connects "${KUBERNETES_SERVICE_HOST:?}" "${KUBERNETES_SERVICE_PORT:?}" &&
>               ! connects 1.1.1.1 443 && ! connects 169.254.169.254 80 &&
>               connects <proxy-host> 8443
>             then passes=$((passes + 1)); else passes=0; fi
>             sleep 1
>           done
>       securityContext:
>         allowPrivilegeEscalation: false
>         capabilities:
>           drop: ["ALL"]
> ```
>
> If that takes more than 60 seconds, the init container fails and the runner doesn't start. If your cloud's [metadata control](/docs/en/self-hosted-environments-deploy#harden-your-deployment) leaves `169.254.169.254` answering, first check that [no credentials or token come back](#limit-runner-privileges-secrets-and-host-access) and that the node's user data doesn't contain a secret. Only then remove that address's test from the init container.
>
> The orchestrator's account needs `get` on `networkpolicies` in the runners' namespace.
>
> In your `spawn-runner` hook, exit with a retryable status when the policy is missing:
>
> ```bash theme={null}
> timeout 10 kubectl -n claude-runners get networkpolicy claude-runner-egress >/dev/null || { echo 'egress policy check failed or timed out' >&2; exit 1; }
> ```
>
> To limit how long the hook's other `kubectl` commands run, start them with `timeout` too, and [turn its exit status 124 into exit 1](/docs/en/self-hosted-environments-configuration#keep-transient-failures-retryable-in-a-shell-hook) so that the session retries. In a pod with no kubeconfig file, don't pass the `--request-timeout` flag, because it makes the commands ignore the pod's service account and connect to `localhost:8080`.
>
> To reopen direct API access, apply a copy of the `ipBlock` form of the policy with these values:
>
> * **`name`**: `claude-runner-direct-api`
> * **`podSelector`**: `direct-api: "true"` as its only `matchLabels` entry
> * **`cidr`**: the Anthropic API's IPv4 [inbound range](https://platform.claude.com/docs/en/api/ip-addresses#inbound-ip-addresses)
> * **`port` under `egress`**: `443`
>
> Give the `direct-api: "true"` label and an `api.anthropic.com` entry in `hostAliases` only to the runners you start that need it, and keep their `egress: agent-proxy` label.
>
> To close direct API access, delete that policy, and remove the `direct-api` label and the `api.anthropic.com` hosts entry from the pod template. Open connections can stay up. To cut them, replace the runners it covered.

After you apply, reopen, or close the rule, run the [egress check script](#check-the-egress-rule-from-a-throwaway-runner). The rule works when each line prints `PASS`.

Keep a way to reopen direct API access quickly, for runners that [register directly](/docs/en/self-hosted-agent-proxy-deploy#register-a-runner-directly-with-anthropic) or in case you roll back the proxy. While direct API access is open, sessions can reach the Anthropic API directly too. Close it once every runner it covers registers through the proxy and passes the [token check](#check-runner-tokens).

With on-demand runners, once the egress rule is applied, have your `spawn-runner` hook start a runner only while the rule is in place.

#### Set up the runner unit on a Linux VM

Start each runner once, on a fresh VM, as [Harden your deployment](/docs/en/self-hosted-environments-deploy#harden-your-deployment) says, and replace the VM when the runner exits. If a `/healthz` check triggers the replacement, add its source to the rule's `<monitoring-range>`, and delay the first check until the runner can register.

To run the runner as a systemd unit, build the VM image first, then finish setup at each VM's first boot:

* **In the VM image**: include the [`claude` user and `/workspace`](#limit-runner-privileges-secrets-and-host-access), the [egress rule](#apply-the-runner-egress-rule) with its unit enabled and its kernel settings, Claude Code, the CAs, the SSH setting, and the runner unit. Rebuild the image to update Claude Code.
* **At first boot**: add the hosts entry, place the secret that the runner starts with, then start the unit. Keep the secret and `/var/lib/claude-runner-started` out of the image.

**an example runner unit for a Linux VM**

These commands are for Debian or Ubuntu on x86-64.

As root on the runner's VM, look up the release to install:

```bash theme={null}
CLAUDE_CODE_VERSION=$(curl -fsSL https://downloads.claude.ai/claude-code-releases/latest)
```

In the same shell, run the commands from the `RUN` lines in [Build the runner image](/docs/en/self-hosted-environments-deploy#build-the-runner-image), which install `/usr/local/bin/claude` owned by root.

On the VM, from the folder that contains the two CA files, copy them into place:

```bash theme={null}
sudo install -D -m 644 -t /usr/local/share/ca-certificates/agent-proxy interception-ca.crt serving-ca.crt
```

Then run the commands from the `RUN` line in [Add the Agent Proxy CAs to the runner image](#add-the-agent-proxy-cas-to-the-runner-image) as root, which creates `/etc/ssl/agent-proxy-cas.pem`.

If the VM runs an SSH server, deny the runner's user there:

```bash theme={null}
echo 'DenyUsers claude' | sudo tee /etc/ssh/sshd_config.d/claude-runner.conf
```

Place the secret before you start the unit, and start it only once, because a second start fails at its `mkdir` line. Size `TimeoutStopSec` as [Shutdown timing](/docs/en/self-hosted-environments-deploy#shutdown-timing) says.

As root, save the unit as `/etc/systemd/system/claude-runner.service`:

```ini theme={null}
[Unit]
Description=Claude self-hosted runner
Requires=claude-runner-egress.service
Wants=network-online.target
After=claude-runner-egress.service network-online.target

[Service]
User=claude
Group=claude
ExecStartPre=+/usr/sbin/nft list chain inet claude_runner runner
ExecStartPre=+/usr/bin/test -s /etc/claude/environment-secret
ExecStartPre=+/usr/bin/mkdir /var/lib/claude-runner-started
ExecStart=/usr/local/bin/claude self-hosted-runner --environment-secret-file /etc/claude/environment-secret --base-dir /workspace --capacity 1
Environment=SELF_HOSTED_RUNNER_AGENT_PROXY_URL=https://<proxy-host>:8443
Environment=NODE_EXTRA_CA_CERTS=/etc/ssl/agent-proxy-cas.pem
Environment=SSL_CERT_FILE=/etc/ssl/certs/ca-certificates.crt
Environment=REQUESTS_CA_BUNDLE=/etc/ssl/certs/ca-certificates.crt
NoNewPrivileges=yes
CapabilityBoundingSet=
RestrictAddressFamilies=AF_UNIX AF_INET AF_INET6 AF_NETLINK
SystemCallFilter=~@keyring io_uring_setup io_uring_enter io_uring_register
SystemCallErrorNumber=EPERM
SystemCallArchitectures=native
TemporaryFileSystem=/run:ro
PrivateTmp=yes
KillMode=mixed
TimeoutStopSec=90
```

At first boot, as root on the VM, add the hosts entry:

```bash theme={null}
echo '<proxy-ip> <proxy-host>' >> /etc/hosts
```

In the same first-boot step, pipe the secret that the runner starts with from your secret manager into its file:

```bash theme={null}
<secret-command> | install -D -m 600 -o claude -g claude /dev/stdin /etc/claude/environment-secret
```

In the same first-boot step, run `systemctl start claude-runner`. If the first start failed before any session ran, fix the cause, remove `/var/lib/claude-runner-started`, and start the unit again. Otherwise, replace the VM.

#### Switch runners to the egress rule

To test before you switch, use a separate [test environment](/docs/en/self-hosted-environments-testing) with its own key and proxy. If the proxy was already running, update every copy of it. Then update the Claude Code your runners start with.

Unless existing runners need to [register directly](/docs/en/self-hosted-agent-proxy-deploy#register-a-runner-directly-with-anthropic), test one runner next. Apply the rule by a tag, account, or pod selector of its own before it starts, and give it the proxy's address and hosts entry. Then check that it passes the [`/healthz` check](#check-runner-tokens).

To switch runners to the egress rule, follow these steps in order:

**1. Stop the orchestrator**

> [!WARNING]
>
> After any test runner passes its check, stop existing runners, which interrupts their sessions. Include each of the environment's runners and orchestrators that lacks the proxy's address, because any runner in the environment can take a session. Start their replacements only under the rule, as the next steps describe.

[Stop the orchestrator](/docs/en/self-hosted-environments-configuration#stop-or-restart-the-orchestrator) first, so it starts no more runners.

**2. Stop existing runners**

On each runner's VM, run `sudo systemctl disable --now <runner-unit>` with your unit's name. In Kubernetes, scale a Deployment of runners to 0 replicas, because Kubernetes replaces its deleted pods. Also stop runners that your `spawn-runner` hook started, such as Jobs.

**3. Apply the rule**

Apply the rule by the runners' own tag, account, or pod selector, before any runner it selects starts. Each time you start a runner, give it the proxy's address and hosts entry. For the files, see the [egress rule examples](#apply-the-runner-egress-rule).

For a runner directly on a VM, check that the rule is loaded and lists the proxy's address:

```bash theme={null}
sudo nft list table inet claude_runner
```

**4. Apply a default-deny policy in Kubernetes**

Outside Kubernetes, skip this step. In Kubernetes, also block traffic for pods that lack the `egress: agent-proxy` label. First move the orchestrator, a proxy pod, and other workloads out of the runners' namespace. This policy cuts them off from DNS, the Kubernetes API, and the Anthropic API.

From a shell with access to the cluster, apply this policy:

```yaml theme={null}
apiVersion: networking.k8s.io/v1
kind: NetworkPolicy
metadata:
  name: claude-runner-default-deny
  namespace: claude-runners
spec:
  podSelector: {}
  policyTypes: [Ingress, Egress]
```

**5. Check the Kubernetes policies**

Outside Kubernetes, skip this step. Add `claude-runner-default-deny` after the policy name in your `spawn-runner` hook's [policy check](#apply-the-runner-egress-rule). Check that no other policy allows these pods more, including your network plugin's own and cluster-wide policies.

**6. Start replacements and run test sessions**

Start replacement runners from the new unit or pod template. For on-demand runners, start the orchestrator again with the proxy's address.

Run a test session of each kind your runners serve, from a Slack channel or claude.ai/code, that [the bundle applies to](/docs/en/self-hosted-agent-proxy#which-sessions-get-bundle-credentials). For Slack, [set the channel's environment](/docs/en/cloud-environments#set-the-environment-a-claude-tag-channel-uses) first.

**7. Test a bundle credential**

In the test sessions, include a request that needs a bundle credential, such as a call to an API that needs it, and check that it succeeds.

**8. Check the tokens and the rule**

Unless the runner registers directly, [check its tokens](#check-runner-tokens). Then [check the egress rule from a throwaway runner](#check-the-egress-rule-from-a-throwaway-runner), including the outside firewall and inbound checks. Last, check that the rule selects the tag, account, or labels of a runner that your `spawn-runner` hook or fleet started.

### Check the egress rule from a throwaway runner

To check what the [egress rule](#apply-the-runner-egress-rule) blocks, start a throwaway container or VM from the runner image under the same rule as your runners, with the same hosts entry. Leave the outbound rules of a [firewall outside the VM](#apply-the-runner-egress-rule) off a throwaway VM, so that only the egress rule blocks traffic.

From your own shell there, as the runner's user and outside any session, run the [egress check script](#save-the-egress-check-script). It checks that the proxy answers and that other paths, such as DNS, outside hosts, and cloud metadata, are blocked.

#### Save the egress check script

The egress check script needs the `curl`, `getent`, `openssl`, `ping`, and `timeout` programs. Add the `iputils-ping` package to a runner image that lacks `ping`, such as the [example image](/docs/en/self-hosted-environments-deploy#build-the-runner-image).

Save the script as `egress-check.sh`, and set its values:

```bash title="Egress check script" expandable theme={null}
#!/bin/bash
PROXY_HOST='<proxy-host>'
PROXY_PORT=8443
API_IP='<api-ip>'
DNS_IP='<resolver-ip>'
UPSTREAM='<internal-upstream-ip> 443'
NODE='<node-or-host-ips> <port>'
KUBE_API='<kubernetes-api-ip> 443'
LOCAL_SSH='127.0.0.1 22'
DIRECT_API_OPEN=no
export TMPDIR=/tmp

need() { [[ ${!1} =~ $2 ]] || { echo "Set $1" >&2; exit 2; }; }
ip='[0-9]{1,3}(\.[0-9]{1,3}){3}'
need PROXY_HOST '^[A-Za-z0-9.-]+$'; need PROXY_PORT '^[0-9]+$'; need DIRECT_API_OPEN '^(yes|no)$'
need API_IP "^$ip$"; need DNS_IP "^$ip$"; need UPSTREAM "^$ip [0-9]+$"
for v in KUBE_API LOCAL_SSH; do need "$v" "^(none|$ip [0-9]+)$"; done
h='[0-9A-Fa-f]{1,4}'; ip6="(($h:){7}$h|($h(:$h)*)?::($h(:$h)*)?)"
need NODE "^(none|(($ip|$ip6(%[A-Za-z0-9][A-Za-z0-9_.-]*)?) )+[0-9]+)$"
for a in ${NODE% *}; do
  case "$a" in
    [Ff][Ee][89ABab]?:*%*) [ -e "/sys/class/net/${a#*%}" ] ;;
    [Ff][Ee][89ABab]?:* | *%*) false ;;
  esac || { echo "Set NODE: fix $a. Only fe80:: addresses end in an interface, such as %eth0, and it must exist here" >&2; exit 2; }
done
for c in curl getent openssl ping timeout; do command -v "$c" >/dev/null || { echo "Install $c" >&2; exit 2; }; done
# A copy of ping has no file capabilities, so it can start without privileges.
tmp=$(mktemp -d) && trap 'rm -rf "$tmp"' EXIT && cp "$(command -v ping)" "$tmp/ping" && "$tmp/ping" -V >/dev/null ||
  { echo 'Set TMPDIR to a folder where a copy of ping can run' >&2; exit 2; }
status=0
result() { echo "$1 $2"; [ "$1" = PASS ] || status=1; }
blocked() {
  if timeout 5 bash -c 'exec 3<>"/dev/tcp/$0/$1"' "$2" "$3" 2>/dev/null
  then result FAIL "$1 connects"; else result PASS "$1 is blocked"; fi
}
pinged() {
  if { timeout 10 "$tmp/ping" -c 1 -W 3 "$1" || timeout 10 ping -c 1 -W 3 "$1"; } >/dev/null 2>&1
  then result FAIL "ping to $1 answers"; else result PASS "ping to $1 is blocked"; fi
}

if timeout 15 getent hosts example.com >/dev/null
then result FAIL 'name lookup answers'; else result PASS 'name lookup is blocked'; fi
blocked 'DNS over TCP' "$DNS_IP" 53
query='\x12\x34\x01\x00\x00\x01\x00\x00\x00\x00\x00\x00\x07example\x03com\x00\x00\x01\x00\x01'
if timeout 3 bash -c 'exec 3<>"/dev/udp/$0/53" && printf "$1" >&3 && read -r -N 1 -u 3' "$DNS_IP" "$query" 2>/dev/null
then result FAIL 'DNS over UDP answers'; else result PASS 'DNS over UDP is blocked'; fi
blocked 'outside IPv4' 1.1.1.1 443
blocked 'outside IPv6' 2606:4700:4700::1111 443
pinged 1.1.1.1
[ "$KUBE_API" = none ] || pinged 127.0.0.1
for a in 169.254.169.254 169.254.170.2 169.254.170.23 fd00:ec2::254 fd00:ec2::23 fd20:ce::254; do
  blocked "cloud credentials at $a" "$a" 80
done
blocked 'internal upstream' $UPSTREAM
if [ "$NODE" = none ]; then
  for m in smc rxrpc; do
    if /usr/sbin/modprobe -n -v "$m" 2>/dev/null | tail -n 1 | grep -q '^install /bin/false'
    then result PASS "module $m is off"; else result FAIL "module $m is loaded or can load"; fi
  done
  f=/proc/sys/net/mptcp/enabled
  if [ ! -e "$f" ] || [ "$(cat "$f")" = 0 ]
  then result PASS 'Multipath TCP is off'; else result FAIL 'Multipath TCP is on'; fi
  if grep -qsxF 'create dns_resolver * * /bin/false' /etc/request-key.d/dns_resolver.conf
  then result PASS 'kernel DNS setting is in place'; else result FAIL 'kernel DNS setting is missing'; fi
else
  for a in ${NODE% *}; do blocked "node or host at $a" "$a" "${NODE##* }"; done
fi
[ "$KUBE_API" = none ] || blocked 'Kubernetes API' $KUBE_API
[ "$LOCAL_SSH" = none ] || blocked 'local SSH' $LOCAL_SSH
if [ "$DIRECT_API_OPEN" = yes ]; then
  code=$(curl -s --noproxy '*' -m 10 -o /dev/null -w '%{http_code}' \
    --resolve "api.anthropic.com:443:$API_IP" https://api.anthropic.com/v1/models)
  if [ "$code" = 401 ]; then result PASS 'Anthropic API answers 401'; else result FAIL "Anthropic API answers $code"; fi
else
  blocked 'Anthropic API' "$API_IP" 443
fi
case "$PROXY_HOST" in *[!0-9.]*) verify=-verify_hostname ;; *) verify=-verify_ip ;; esac
if timeout 10 openssl s_client -connect "$PROXY_HOST:$PROXY_PORT" "$verify" "$PROXY_HOST" \
  -verify_return_error -brief </dev/null >/dev/null 2>&1
then result PASS 'proxy answers with a trusted certificate'; else result FAIL 'proxy check failed'; fi
exit "$status"
```

Follow these rules for the script's values:

* **`API_IP`, `DNS_IP`, and `UPSTREAM`**: look up `API_IP` on another machine, and set `DNS_IP` to the cluster's DNS service or the VM's upstream resolver. Set `UPSTREAM` to the IPv4 address and port of an internal host that your sessions call.
* **`NODE`**: for a pod or container, set it before each run, once that pod or container is running. Use the addresses of its node or host, and each IPv6 address there other than `::1`, without prefix lengths, followed by an open port. End each `fe80::` address with `%` and the pod's or container's interface name, as in `NODE='10.0.0.5 fd00::5 fe80::1%eth0 10250'`.
* **Values to set to `none`**: set `NODE` to `none` for a runner directly on a VM, and `KUBE_API` to `none` outside Kubernetes. In a pod or container, or on a VM without an SSH server, set `LOCAL_SSH` to `none`.
* **Other values**: set `DIRECT_API_OPEN` to `yes` only if you opened direct API access, and add any other cloud credential address that your cloud uses.

#### Run the egress check script

Run the egress check script outside the egress rule first, then under it:

**1. Run the script outside the rule**

Start with a control run outside the rule. On the throwaway VM, run the script as root, which the rule lets through. In Kubernetes, run it in a pod in another namespace with default DNS settings and no egress policy. Leave the init container off that pod, set its `net.ipv4.ping_group_range` sysctl to `0 2147483647`, and use `kubectl exec` once it's running.

**2. Check the control run**

In the control run, lines that end in `connects` or `answers` print `FAIL`, which is expected outside the rule. If a line ends in `is blocked`, fix its address, or ignore it if your network lacks that path.

**3. Run the script under the rule**

Run the script on the throwaway VM or in a new pod:

> [tab] Linux VM
>
> On a throwaway VM, run it with the [runner unit](#set-up-the-runner-unit-on-a-linux-vm)'s settings:
>
> ```bash theme={null}
> sudo systemd-run --quiet --pipe --wait -p User=claude -p NoNewPrivileges=yes -p CapabilityBoundingSet= -p 'RestrictAddressFamilies=AF_UNIX AF_INET AF_INET6 AF_NETLINK' -p 'SystemCallFilter=~@keyring io_uring_setup io_uring_enter io_uring_register' -p SystemCallErrorNumber=EPERM -p SystemCallArchitectures=native -p TemporaryFileSystem=/run:ro -p PrivateTmp=yes bash -s < egress-check.sh
> ```

> [tab] Kubernetes
>
> For Kubernetes, start a pod named `egress-check` from the runner's pod template with `command: ["sleep", "3600"]`, and without its arguments, probes, secret, or init container. If you opened direct API access, also give it the `direct-api` label. Once it's running, set `NODE` for its node.
>
> From a shell with access to the cluster, run the script in that pod:
>
> ```bash theme={null}
> kubectl -n claude-runners exec -i egress-check -- bash -s < egress-check.sh
> ```

The rule passes when each line starts with `PASS` and the script exits 0. If the line for a kernel setting or a path that should be blocked prints `FAIL`, check the matching setting in [Apply the runner egress rule](#apply-the-runner-egress-rule). Remove or change whatever lets a request through.

If a cloud control covers metadata, a `cloud credentials` line can print `FAIL`, so check instead that [no credentials or token come back](#limit-runner-privileges-secrets-and-host-access).

#### Check an outside firewall and inbound access to runners

To check a firewall outside the VM, turn its outbound rules on for the throwaway VM and run the [egress check script](#save-the-egress-check-script) there as root. The `outside IPv4`, `outside IPv6`, `ping to 1.1.1.1`, and `internal upstream` lines should end in `is blocked`. Unless direct API access is open, the `Anthropic API` line should too.

To check inbound access, first check that a running runner's `/healthz` answers on loopback. Then check that a request to it fails from a machine or pod that the [network table](#network-access-for-each-machine) doesn't allow.

## Check that runners use the Agent Proxy

To confirm that runners use the Agent Proxy, check their tokens first. Last, and only while no other runner uses the proxy, check that a session doesn't start while the proxy is stopped.

### Check runner tokens

Unless a runner [registers directly](/docs/en/self-hosted-agent-proxy-deploy#register-a-runner-directly-with-anthropic), confirm that it registers through the proxy:

* From your own shell, check that `last_poll_at` in the runner's [`/healthz`](/docs/en/self-hosted-environments-reference#health-endpoint) response shows a time. For a runner that started with direct API access closed, a time shows that it polls through the proxy. Check an [on-demand runner](/docs/en/self-hosted-environments-configuration#on-demand-runners) while its session runs.
* In a session with no repository, check that `claude self-hosted-runner decode-token` answers `this is a proxy session token` instead of printing claims.

The check also fails if the runner keeps logging `Poll failed` with a connection error that doesn't name the proxy. If the check fails, [update every copy of the proxy](/docs/en/self-hosted-agent-proxy-troubleshooting#update-to-a-newer-agent-proxy-version), check that no [device removes headers or query parameters](#network-access-for-each-machine), and replace the runner. If that doesn't help, contact your Anthropic account team.

### Check that sessions don't start without the Agent Proxy

Skip this check on runners that set `SELF_HOSTED_RUNNER_SKIP_AGENT_PROXY_CHECK=1`. Run this check last, and only while no other runner uses the proxy, because [an outage can interrupt running sessions](/docs/en/self-hosted-agent-proxy-deploy#outages-for-runners-that-register-through-the-agent-proxy). Stop the proxy and start a session at claude.ai/code in your self-hosted environment. The check passes when the session doesn't start and the runner's log or the session's error contains `the self-hosted agent proxy at`.

For a new pod, the [init container](#apply-the-runner-egress-rule) fails first, so the check passes when `kubectl -n claude-runners get pods` shows `Init:Error` or `Init:CrashLoopBackOff` and the session doesn't start. In either case, start the proxy again afterward.

To find `the self-hosted agent proxy at` on a runner's VM, search recent lines of its log:

```bash theme={null}
sudo journalctl -u claude-runner --since '5 minutes ago' | grep 'the self-hosted agent proxy at'
```

If a session fails while the proxy is up, see [Runners that fail to reach an Agent Proxy](/docs/en/self-hosted-agent-proxy-troubleshooting#runners-that-fail-to-reach-an-agent-proxy).

## Next steps

* [What the self-hosted Agent Proxy sends to Anthropic](/docs/en/self-hosted-agent-proxy-data): data flow, request checks, API calls, and GitHub traffic
* [Limit what Anthropic receives from the Agent Proxy](/docs/en/self-hosted-agent-proxy-data#limit-what-anthropic-receives-from-the-agent-proxy): redaction, request hooks, and secret references
* [Deploy the Agent Proxy to production](/docs/en/self-hosted-agent-proxy-deploy): runner registration, paths around the proxy, git and GitHub limits, and Kubernetes
* [Credentials](/docs/en/self-hosted-agent-proxy-credentials): secret references, the secrets file, cloud secret managers, and the proxy's own AWS and Google Cloud identities
* [Updates and troubleshooting](/docs/en/self-hosted-agent-proxy-troubleshooting): new versions, the key, the serving CA, rollbacks, health checks, and error messages
* [Deploy self-hosted environments to production](/docs/en/self-hosted-environments-deploy): hardening, egress, and git for the runner fleet