# Update and troubleshoot the self-hosted Agent Proxy
Source: https://code.claude.com/docs/en/self-hosted-agent-proxy-troubleshooting

Update or roll back the self-hosted Agent Proxy, respond to a leaked key or exposed machine, and look up the errors the proxy shows.

Update a running [self-hosted Agent Proxy](/docs/en/self-hosted-agent-proxy), replace its Agent Proxy key or its serving certificate authority (CA), or roll back an update. To handle an incident, go to [Respond to a leaked Agent Proxy key](#respond-to-a-leaked-agent-proxy-key) or [Respond to an exposed Agent Proxy machine](#respond-to-an-exposed-agent-proxy-machine). If the proxy, a runner, or a session fails, see [Troubleshoot the self-hosted Agent Proxy](#troubleshoot-the-self-hosted-agent-proxy).

## Update the Agent Proxy or replace its key

To update the Agent Proxy, update its Claude Code. Each Claude Code version pins one proxy version and its SHA-256, downloads that version when it's missing, and refuses one whose hash differs. The proxy changes version only when it restarts.

First [check whether to update the proxy in place](#check-whether-to-update-the-agent-proxy-in-place). Then [update to a newer version](#update-to-a-newer-agent-proxy-version) or [replace the Agent Proxy key](#replace-the-agent-proxy-key). Don't move the proxy to an older Claude Code, except to [roll back](#roll-back-an-agent-proxy-update).

> [!WARNING]
>
> If your [secrets file](/docs/en/self-hosted-agent-proxy-credentials#secrets-file-entries) has an `identity:` entry, a newer proxy can allow cloud calls that your current one refuses, AWS writes and secret reads included. Before you update in place or set up a new proxy, limit the entry's hosts and the grants of the proxy's cloud identity to what the proxy and sessions need. Also set the variable that [blocks dangerous cloud calls](/docs/en/self-hosted-agent-proxy-credentials#block-dangerous-cloud-calls-from-the-proxy%E2%80%99s-identity).

## Check whether to update the Agent Proxy in place

Update an Agent Proxy in place, keeping its account, key path, settings, and CAs, only when it meets these conditions:

* Nothing but root and the proxy's account can change the proxy's program, settings, and [request hooks](/docs/en/self-hosted-agent-proxy-hooks#request-hooks). If another non-root account controls the proxy, don't give the proxy a new Agent Proxy key either.
* Its account is a non-root account that serves the proxy alone, without `sudo` or a group that gives root, including through the unit's `Group=` or `SupplementaryGroups=`. The [unit](/docs/en/self-hosted-agent-proxy-setup#write-the-agent-proxy-service) is the proxy's systemd service file.
* Its unit and drop-ins run nothing as root. Look for `PermissionsStartOnly` and an `Exec` prefix that contains `+` or `!`.

Otherwise, [set up a new proxy](/docs/en/self-hosted-agent-proxy-setup#set-up-the-self-hosted-agent-proxy) on a machine of its own. Unless the old proxy [may be exposed](#respond-to-an-exposed-agent-proxy-machine), keep it running, with its account, files, and key, until a runner's session has worked through the new one.

## Update to a newer Agent Proxy version

Update every copy of the proxy first, then update its runners. If your secrets file has an `identity:` entry, [limit its cloud access first](#update-the-agent-proxy-or-replace-its-key). In Kubernetes, roll out a new proxy image with the new Claude Code, and [wait for the rollout](/docs/en/self-hosted-agent-proxy-deploy#wait-for-an-agent-proxy-rollout-to-finish). To update a runner, replace it with one that has the new Claude Code, then [check that it uses the proxy](/docs/en/self-hosted-agent-proxy-setup#check-that-runners-use-the-agent-proxy). Replacing a running runner interrupts its sessions.

On the proxy's VM, run these commands in your own terminal, from your own login. They run the `claude` in the unit's `ExecStart` as the proxy's account, so use your unit's account and path:

**1. Record the current version**

Print the version, and record it for a rollback with the unit, settings, request hook, and file owners and modes:

```bash theme={null}
sudo -u agent-proxy -H /var/lib/agent-proxy/.local/bin/claude --version
```

As root, keep copies of the unit, its drop-ins, and any hooks folder or `EnvironmentFile=` file it names, in a folder that only root can read or write. Omit the key and CA files.

**2. Update Claude Code**

Update the proxy account's Claude Code:

```bash theme={null}
sudo -u agent-proxy -H /var/lib/agent-proxy/.local/bin/claude update
```

It prints `Successfully updated from` with the old and new versions.

**3. Download the new proxy version**

Use the same key file and corporate egress proxy settings as for [`doctor`](#health-checks-for-the-agent-proxy). If the unit sets the `XDG_DATA_HOME` environment variable, add `env XDG_DATA_HOME=<path>` after `-H`, here and for `doctor`.

Download the proxy version that the new Claude Code pins:

```bash theme={null}
sudo -u agent-proxy -H /var/lib/agent-proxy/.local/bin/claude self-hosted-agent-proxy download --key-file /etc/agent-proxy/agent-proxy-key
```

It prints `downloaded` or `already cached:`. The running proxy keeps its version until it restarts.

**4. Restart and check the proxy**

A runner that starts during the restart can fail to register and exit. If the proxy stays down [longer than a runner's lease](/docs/en/self-hosted-agent-proxy-deploy#outages-for-runners-that-register-through-the-agent-proxy), the runner can exit and interrupt its sessions.

On the proxy's VM, restart the proxy:

```bash theme={null}
sudo systemctl restart agent-proxy
```

Check that this `/readyz` request prints `200` within about 30 seconds:

```bash theme={null}
curl -s -o /dev/null -w '%{http_code}\n' http://127.0.0.1:8081/readyz
```

Run `doctor`, and check that its `pinned version:`, `API:`, and `proxy on this machine` lines show a check mark:

```bash theme={null}
sudo -u agent-proxy -H /var/lib/agent-proxy/.local/bin/claude self-hosted-agent-proxy doctor --key-file /etc/agent-proxy/agent-proxy-key
```

If a check fails, see [Errors from the Agent Proxy](#errors-from-the-agent-proxy). Keep the old Claude Code and proxy version on disk until a runner's session has worked through the updated proxy.

If you use these features, check them after the update too:

* **A request hook**: repeat steps 4 and 5 of [Install a request hook](/docs/en/self-hosted-agent-proxy-hooks#install-a-request-hook).
* **[Anthropic-managed git](/docs/en/self-hosted-environments-deploy#use-the-anthropic-git-proxy)**: from a session, push to a throwaway branch.
* **Blocks on dangerous cloud calls**: look in the proxy's log for an [`agent_proxy_dangerous_cloud_calls_blocked` line](/docs/en/self-hosted-agent-proxy-credentials#block-dangerous-cloud-calls-from-the-proxy%E2%80%99s-identity) after the restart.

If requests start to fail with a TLS error, a 502, or a 403, see [TLS failures with a new or updated Agent Proxy](#tls-failures-with-a-new-or-updated-agent-proxy).

## Replace the Agent Proxy key

If your Agent Proxy key may have leaked, follow [Respond to a leaked Agent Proxy key](#respond-to-a-leaked-agent-proxy-key). For a planned replacement, revoke the old key only after the new one is in place and the `API:` line of [`doctor`](#health-checks-for-the-agent-proxy) passes. Before you issue the new key, have the command or script that writes it ready, and confirm where it writes the key.

**1. Put the new key in place**

Follow the key rules for your platform:

> [tab] Linux VM
>
> Use the rules and key script in [Issue and place the Agent Proxy key](/docs/en/self-hosted-agent-proxy-setup#issue-and-place-the-agent-proxy-key), and write to the existing file.
>
> In your own terminal, start the script, then issue the key and paste it when the script asks for it:
>
> ```bash theme={null}
> sudo -u agent-proxy bash /usr/local/sbin/save-agent-proxy-key
> ```
>
> The script prints `Saved`. If the old key was already wrong, expired, or revoked, [restart the proxy](/docs/en/self-hosted-agent-proxy-deploy#outages-for-runners-that-register-through-the-agent-proxy) next.

> [tab] Kubernetes
>
> Confirm that the cluster still meets [both conditions for a proxy pod](/docs/en/self-hosted-agent-proxy-deploy#run-the-agent-proxy-in-a-kubernetes-pod). Put the key in a [new Secret](/docs/en/self-hosted-agent-proxy-deploy#place-an-agent-proxy-key-in-a-pod), point the pod at it, and roll out the changed pod spec. If the proxy stays down [longer than a runner's lease](/docs/en/self-hosted-agent-proxy-deploy#outages-for-runners-that-register-through-the-agent-proxy), the runner can exit and interrupt its sessions. [Wait for the rollout](/docs/en/self-hosted-agent-proxy-deploy#wait-for-an-agent-proxy-rollout-to-finish) before you check the key.

**2. Check the new key**

Run `doctor` as [Health checks for the Agent Proxy](#health-checks-for-the-agent-proxy) says, such as with this command on the proxy's VM:

```bash theme={null}
sudo -u agent-proxy -H /var/lib/agent-proxy/.local/bin/claude self-hosted-agent-proxy doctor --key-file /etc/agent-proxy/agent-proxy-key
```

Check that its `API:` line ends in `answered and took the agent proxy key`. If it doesn't, see [Errors from the Agent Proxy](#errors-from-the-agent-proxy).

**3. Revoke the old key**

Revoke the old key in [**Organization settings > Cloud environments**](https://claude.ai/admin-settings/cloud-environments). On a VM, the proxy then normally switches to the new key without a restart. `/readyz` can answer 503 briefly while it does.

**4. Check that the proxy is ready**

On the proxy's machine, check that `/readyz` settles on `200`:

```bash theme={null}
curl -s -o /dev/null -w '%{http_code}\n' http://127.0.0.1:8081/readyz
```

For pods with `/readyz` as the readiness probe, you can [list the pods](/docs/en/self-hosted-agent-proxy-deploy#wait-for-an-agent-proxy-rollout-to-finish) instead. Two minutes after you revoke the old key, check that each pod is ready.

## Replace the serving CA of the Agent Proxy

To renew the listener certificate, replace the serving CA too, because the [CA script](/docs/en/self-hosted-agent-proxy-setup#make-the-agent-proxy-cas-and-listener-certificate) deletes that CA's key. Run the script with `DEST` set to a new folder, and delete that folder when you finish. Use only the new `serving-ca.crt`, `tls.crt`, and `tls.key`. To replace the interception CA, use only the new `interception-ca.pem` and `interception-ca.crt`.

A replacement of either CA must meet these conditions:

* **Trust first**: [add the new CA beside the old one on every runner and check its fingerprint](/docs/en/self-hosted-agent-proxy-setup#trust-the-cas-of-a-self-hosted-agent-proxy). Before you restart the proxy with the new files, replace running runners, which interrupts their sessions, so that each runner starts with both CAs.
* **A way back**: keep the old files until a session works through the proxy. Then delete them, and remove the old CA from the runners.
* **In a pod**: use the [pod's `DEST` and `OWNER` values](/docs/en/self-hosted-agent-proxy-deploy#requirements-for-the-agent-proxy-pod), put the new files in a [new Secret](/docs/en/self-hosted-agent-proxy-deploy#place-an-agent-proxy-key-in-a-pod), point the pod at it, and [wait for the rollout](/docs/en/self-hosted-agent-proxy-deploy#wait-for-an-agent-proxy-rollout-to-finish).

On a VM, set `PROXY_SAN` in the script to the address runners connect to. Once every runner trusts the new CA, follow these steps:

**1. Copy the new files**

As root, copy that CA's new files into `/etc/agent-proxy` with `cp -a --backup=simple --suffix=-old`, which keeps each old file with `-old` added to its name. Run the copy once, because a second run overwrites those files.

**2. Restart and check the proxy**

[Restart the proxy](/docs/en/self-hosted-agent-proxy-deploy#outages-for-runners-that-register-through-the-agent-proxy), and repeat the checks in [Start and check the Agent Proxy](/docs/en/self-hosted-agent-proxy-setup#start-and-check-the-agent-proxy). To go back, rename each `-old` file over the new one, and restart the proxy again.

Then delete the new folder, which still contains private keys.

If the proxy's address changes, repeat [Point runners at the Agent Proxy](/docs/en/self-hosted-agent-proxy-setup#point-runners-at-the-agent-proxy) with a certificate that names the new address.

## Respond to a leaked Agent Proxy key

If your Agent Proxy key may have leaked, revoke it first. Then replace it and the saved credentials that apply to sessions in its environment, whether in a [Claude Tag bundle](https://claude.com/docs/claude-tag/concepts/glossary#bundle) or added without one. If more than the key may be exposed, such as the proxy's other files, its Kubernetes Secrets, or its cloud identity, follow [Respond to an exposed Agent Proxy machine](#respond-to-an-exposed-agent-proxy-machine) instead.

**1. Revoke the leaked key**

Revoke the key in [**Organization settings > Cloud environments**](https://claude.ai/admin-settings/cloud-environments). Until the new key is in place, requests through the proxy can fail and [runners can exit](/docs/en/self-hosted-agent-proxy-deploy#outages-for-runners-that-register-through-the-agent-proxy).

**2. Put a new key in place**

Follow steps 1 and 2 of [Replace the Agent Proxy key](#replace-the-agent-proxy-key), then run the `/readyz` check in that section's step 4.

**3. Rotate saved credentials**

Find each [bundle that applies to sessions in the key's environment](/docs/en/self-hosted-agent-proxy#which-sessions-get-bundle-credentials), and each [connector added without a bundle](https://claude.com/docs/claude-tag/admins/attach-to-scope#add-a-single-connector-repository-plugin-or-skill) that reaches those sessions. For each secret and OAuth sign-in saved there, rotate it at the service that issued it. Then save the new value, or sign in again.

### Respond to an exposed Agent Proxy machine

If more than the Agent Proxy key may be exposed, such as the proxy's other files, Kubernetes Secrets, or cloud identity, treat everything the proxy had or saw as exposed. To replace the proxy, follow these steps:

**1. Cut off the old proxy**

Follow the [steps for a suspected compromise](/docs/en/self-hosted-environments-deploy#after-a-suspected-compromise) for each [environment secret](/docs/en/self-hosted-environments#key-concepts), but wait to start new runners.

Then revoke the Agent Proxy key. Next, shut down the old proxy, and remove its cloud identity's access.

**2. Rotate credentials**

Rotate the credentials that the old proxy could read. Include bundle credentials, those of each [connector added without a bundle](https://claude.com/docs/claude-tag/admins/attach-to-scope#add-a-single-connector-repository-plugin-or-skill), and sign-ins that [sessions sent through it](/docs/en/self-hosted-agent-proxy-data#where-a-session%E2%80%99s-authorization-header-goes).

**3. Set up a new proxy**

Set up a new proxy on a new [VM](/docs/en/self-hosted-agent-proxy-setup#set-up-the-self-hosted-agent-proxy) or [pod](/docs/en/self-hosted-agent-proxy-deploy#run-the-agent-proxy-in-a-kubernetes-pod), with a new key, new CAs, and a new cloud identity if it needs one. Don't reuse the old proxy's files or backups. Apply your settings and [request hook](/docs/en/self-hosted-agent-proxy-hooks#request-hooks) again from copies kept off the old machine. Start new runners last, with the old CAs removed from them.

## Roll back an Agent Proxy update

Before you roll back, reopen the runners' [direct access to the Anthropic API](/docs/en/self-hosted-agent-proxy-deploy#runner-traffic-that-skips-the-agent-proxy). While it's open, sessions can reach the Anthropic API directly too. On runners that [register directly](/docs/en/self-hosted-agent-proxy-deploy#register-a-runner-directly-with-anthropic), sessions still go through the proxy, with tokens that also work without it. For when to close direct API access again, see [Apply the runner egress rule](/docs/en/self-hosted-agent-proxy-setup#apply-the-runner-egress-rule).

Check the record you made before the update against the proxy's machine as it is now. Then restore the recorded version, unit, settings, request hook, and file owners and modes together.

A rollback has these limits:

* **The version**: one that Anthropic still offers for download. On a VM, download it before you stop the proxy, or use one that is still on the VM. A pod downloads the proxy when it starts.
* **The key files**: on a VM, keep the key, `interception-ca.pem`, and `tls.key` owned by the proxy's account at mode 600.
* **Redact settings**: with a [redact setting](/docs/en/self-hosted-agent-proxy-hooks#redact-or-strip-header-and-query-values) on, don't roll back to a version from before you set it, because an older proxy can ignore it and send the real values.
* **Blocks on dangerous cloud calls**: if the restore removes or changes the [variable for these blocks](/docs/en/self-hosted-agent-proxy-credentials#block-dangerous-cloud-calls-from-the-proxy%E2%80%99s-identity), set it again before restarting. An older proxy can ignore it, so rely on the permissions of the proxy's cloud identity and of [saved cloud credentials](/docs/en/self-hosted-agent-proxy#where-the-agent-proxy-gets-credentials) as the limit. Check the restarted proxy's log for a new `agent_proxy_dangerous_cloud_calls_blocked` line. Without one, those blocks are off.

Restore the recorded version on a VM or in Kubernetes:

* **On a VM**: copy the saved files back, delete any drop-in added since the record, and run `sudo systemctl daemon-reload`. As the proxy's account, run `claude install <version>` with the version you recorded, then repeat steps 3 and 4 of the [update](#update-to-a-newer-agent-proxy-version).
* **In Kubernetes**: put the [previous image digest](/docs/en/self-hosted-agent-proxy-deploy#replicas-and-secrets-for-the-agent-proxy-pod) back in the Deployment, roll out the changed pod spec, and [wait for the rollout](/docs/en/self-hosted-agent-proxy-deploy#wait-for-an-agent-proxy-rollout-to-finish).

## Troubleshoot the self-hosted Agent Proxy

When the [self-hosted Agent Proxy](/docs/en/self-hosted-agent-proxy), a runner, or a session fails, start with the [health checks](#health-checks-for-the-agent-proxy), then search this page for the text of the error you saw. For errors on a runner that registers through the proxy, see [Errors on runners that register through the Agent Proxy](/docs/en/self-hosted-agent-proxy-deploy#errors-on-runners-that-register-through-the-agent-proxy).

## Health checks for the Agent Proxy

To see whether the Agent Proxy works, run these checks on the proxy's machine as the proxy's account:

* **Readiness**: `curl http://127.0.0.1:8081/readyz` answers 200 once Anthropic has accepted a [heartbeat](/docs/en/self-hosted-agent-proxy-data#calls-the-agent-proxy-makes-for-itself) from the proxy. It can keep answering 200 for up to 90 seconds after heartbeats start to fail. For a 503 that lasts, see [Errors from the Agent Proxy](#errors-from-the-agent-proxy).
* **`doctor`**: run `claude self-hosted-agent-proxy doctor` as the proxy's account, by the full path of its `claude`. From your own login, it reports failures that are expected there. Set up `doctor` for where the proxy runs:
  * **On a VM**: when the unit sets `SELF_HOSTED_AGENT_PROXY_KEY_FILE`, pass the same path with `--key-file <path>`.
  * **On a VM behind a corporate egress proxy**: when the unit sets `HTTPS_PROXY` or `NO_PROXY`, also set the same values under `env` in the proxy account's `~/.claude/settings.json`, which `doctor` reads. Keep that file readable only by the proxy's account. Write the values in your own terminal and keep them off the command line, because an egress proxy URL can contain a password.
  * **In Kubernetes**: run `doctor` inside the proxy's container. Its update-host line fails when the pod can't reach `downloads.claude.ai`, which is expected.
* **Traffic**: the proxy's log is JSON lines on standard error or in the file that `SELF_HOSTED_AGENT_PROXY_LOG_FILE` names. Look for an `agent_proxy_forward_complete` line for each request that the proxy reads and finishes forwarding. The exceptions are [GitHub traffic that the proxy relays](/docs/en/self-hosted-agent-proxy-data#github-traffic-the-proxy-relays) and WebSocket connections to the Anthropic API.

### What often goes wrong with an Agent Proxy

Check your Agent Proxy setup for each of these problems:

* **Checks from the wrong machine**: check the Anthropic API and the Agent Proxy key from the proxy's machine, not your own computer. An environment's `allowed_source_cidrs` address list can limit the environment to the outbound addresses it names, such as the proxy's and an orchestrator's. To add an address, ask the organization admin who set the list, or contact your Anthropic account team.
* **A broad internal rule**: a rule that allows internal traffic can open the listener to the whole network. Limit it to the runners' real source range.

## Runners that fail to reach an Agent Proxy

Before each session, a runner with the proxy's address tries for 5 seconds to connect to the proxy and complete a TLS handshake, and fails the session if it can't. The message contains `reach the self-hosted agent proxy at`, the proxy's host and port, and the reason.

To fix the failure, run the checks for the reason in the message:

* **A connection failure**: check that the proxy is running, and that this runner resolves its host name and reaches its port. With no DNS, see [Switch runners to the egress rule](/docs/en/self-hosted-agent-proxy-setup#switch-runners-to-the-egress-rule).
* **A certificate or TLS handshake failure**: check that the port is the proxy's TLS port. Check that the listener certificate, `tls.crt`, or a [TLS terminator](/docs/en/self-hosted-agent-proxy-reference#tls-terminators-in-front-of-a-self-hosted-agent-proxy)'s certificate names the host in the proxy's address and is unexpired. Also check that the runner [trusts both CAs](/docs/en/self-hosted-agent-proxy-setup#trust-the-cas-of-a-self-hosted-agent-proxy).
* **This runner couldn't use its CA or client certificate files**: check that each file is valid PEM and that the client key matches the client certificate.

A runner that registers or polls through the proxy can log `on the way through the self-hosted agent proxy at` or `refused the connection (no readable reply)`. If it does, run the same checks.

### Sessions that stay queued after an Agent Proxy outage

On a small [fixed fleet](/docs/en/self-hosted-environments-deploy#scale-the-fleet), sessions can stay queued once every runner has failed them. Bring the proxy back or fix the certificates first, then replace a runner.

## Errors from the Agent Proxy

For errors during setup, start with [If Agent Proxy setup fails](#if-agent-proxy-setup-fails). The Agent Proxy or a session behind it can fail with these errors:

* **An Agent Proxy key that's wrong, expired, or revoked**: Anthropic refuses it, and `/readyz` answers 503. If the key may have leaked, follow [Respond to a leaked Agent Proxy key](#respond-to-a-leaked-agent-proxy-key). Otherwise, follow [Replace the Agent Proxy key](#replace-the-agent-proxy-key), then restart the proxy.
* **`is not available for organizations with restricted compliance settings`**: your organization's compliance settings don't allow the proxy, for example when your organization has [HIPAA enabled](/docs/en/legal-and-compliance#healthcare-compliance-baa), [customer-managed encryption keys](https://platform.claude.com/docs/en/manage-claude/cmek) (CMEK), or [FERPA settings](/docs/en/self-hosted-agent-proxy#bundle-and-compliance-limits-of-the-agent-proxy). Contact your Anthropic account team.
* **An error that says the proxy's version `is no longer supported`**: Anthropic no longer serves that version of the proxy. Update the proxy, as [Update the Agent Proxy or replace its key](#update-the-agent-proxy-or-replace-its-key) says.

### Agent Proxy heartbeats refused with status 401 or 403

When `/readyz` answers 503 and the proxy's log shows heartbeats refused with status 401 or 403, find the cause with `doctor`. Run `claude self-hosted-agent-proxy doctor` as [Health checks for the Agent Proxy](#health-checks-for-the-agent-proxy) says, and read its `API:` line. If the line passes, contact your Anthropic account team.

If the line fails, apply the fix for its message. For `refused to trade the agent proxy key`, go by the reason after `deleted or different environment:`, because the text before it lists several causes:

* **The key is wrong, expired, revoked, or not recognized**: the line says `refused the agent proxy key` or `this key doesn't match our records`. It can also say `refused to trade the agent proxy key`, with a revoked key or token or an unrecognized key as the reason. Follow [Replace the Agent Proxy key](#replace-the-agent-proxy-key), then restart the proxy.
* **An address that the environment doesn't allow**: ask the organization admin who set the environment's [address list](#what-often-goes-wrong-with-an-agent-proxy) to add the proxy's outbound address.
* **An IP address outside the organization's `allowed range`**: add the proxy's outbound address to your organization's [IP allowlist](/docs/en/self-hosted-environments-deploy#harden-your-deployment).
* **Anything else**: check that the proxy's machine reaches the Anthropic API, wait, then run `doctor` again. If it still fails, contact your Anthropic account team.

### Errors on requests through the Agent Proxy

When a session's requests fail or don't reach the Agent Proxy, check for these symptoms:

* **`proxy unavailable: the Anthropic API could not be reached`**: check that the proxy's machine reaches the Anthropic API, and that no [device removes headers or query parameters](/docs/en/self-hosted-agent-proxy-setup#network-access-for-each-machine). Then read `doctor`'s `API:` line as [Agent Proxy heartbeats refused with status 401 or 403](#agent-proxy-heartbeats-refused-with-status-401-or-403) says.
  * **The load**: Anthropic can refuse the proxy's calls when sessions behind your proxies send an unusually high number of requests, such as from a session stuck in a loop. Stop that session.
* **The proxy's log shows nothing for a test session**: check the runner's Claude Code version, and any `claude` that a wrapper script or [lifecycle hook](/docs/en/self-hosted-environments-configuration#lifecycle-hooks) starts. With a `claude` that doesn't support the Agent Proxy, or a wrapper that doesn't pass the runner's environment through, sessions can connect directly. Update each `claude`, have each wrapper pass the runner's environment through, and [apply the runner egress rule](/docs/en/self-hosted-agent-proxy-setup#apply-the-runner-egress-rule).

#### Claude API errors for programs in a session

Claude API calls from a program in a session can fail with these errors:

* **A 403 that says `Access restricted by network policy. Contact IT Administrator.`**: one cause is a program in the session that calls the Claude API with another organization's key. See [Allow API keys from other organizations through the Agent Proxy](/docs/en/self-hosted-agent-proxy-reference#allow-api-keys-from-other-organizations-through-the-agent-proxy).
* **A 400 whose message starts with `Requests sent from a sandbox with restricted network access`**: one cause is a program in the session that calls the Claude API with its own API key and uses web fetch, URL sources, or MCP servers. [Allowing the key's organization](/docs/en/self-hosted-agent-proxy-reference#allow-api-keys-from-other-organizations-through-the-agent-proxy) doesn't allow these features, so run the program outside the session.

#### OAuth and cloud call errors behind the Agent Proxy

A session's requests that use an OAuth 2.0 credential or call a cloud API can fail with these errors:

* **Repeated 401s from a host whose credential uses OAuth 2.0 client credentials**: check that the proxy's machine reaches the token URL directly, and that the client secret is current.
* **A 403 whose body starts with `request refused by the agent proxy, not by Google:`**: one cause is a call with a Google Cloud service account key. The proxy sends the key's access token only on some Cloud Storage JSON API and BigQuery calls. Read the rest of the body for the reason and what to do. Resumable uploads are refused, so set clients to upload in one request.
  * **Path prefix**: the key's path prefix must name the bucket or project and end in `/`, such as `/storage/v1/b/<bucket>/`. Uploads need their own prefix, such as `/upload/storage/v1/b/<bucket>/`. A prefix [doesn't limit the data that a BigQuery job reaches](/docs/en/self-hosted-agent-proxy-setup#limit-bigquery-jobs-that-use-a-service-account-key).
* **A 403 whose body includes `a call that its operator blocks` or `operator blocks S3 and Cloud Storage copies`**: you block that call with the proxy's `SELF_HOSTED_AGENT_PROXY_BLOCK_DANGEROUS_CLOUD_CALLS` setting. Use any alternative that the body names or review [the types you block](/docs/en/self-hosted-agent-proxy-credentials#types-of-cloud-call-the-agent-proxy-can-block).

### Built-in session tool calls refused behind an Agent Proxy

An error with both `nothing was done` and `behind your organization's agent proxy` means Anthropic refused Claude's call to one of the [built-in session tools](/docs/en/self-hosted-environments-configuration#turn-off-built-in-session-tools). For example, Claude tried to start a session in an Anthropic-hosted environment. To start a session in another environment, start it yourself at claude.ai/code.

### TLS failures with a new or updated Agent Proxy

If requests through a new or updated proxy fail, one cause is the proxy's TLS key exchange. A program in a session, a server, a firewall, or a TLS-inspecting device can refuse it.

A refused key exchange can show up in these ways:

* **A 502 with `target TLS handshake failed`**: first rule out the [certificates the proxy trusts](/docs/en/self-hosted-agent-proxy-reference#certificates-the-agent-proxy-trusts).
* **A 403 from a host**: one cause is a firewall in front of the host. First check the request's credentials.
* **An `agent_proxy_mitm_handshake_failed` log line**: first check that the program [trusts the interception CA](/docs/en/self-hosted-agent-proxy-setup#trust-the-cas-of-a-self-hosted-agent-proxy).

To switch the whole proxy to the key exchange of its earlier releases, set the [`SELF_HOSTED_AGENT_PROXY_DISABLE_STRONG_TLS`](/docs/en/self-hosted-agent-proxy-reference#proxy-settings) environment variable to `true` on each copy of the proxy, and restart it. Then repeat the request that failed. Remove the variable and restart the proxy again if the request still fails, or once the program, server, or device accepts the default key exchange.

## If Agent Proxy setup fails

While you fix an error, keep the proxy and its rules in place, and open only the network paths these pages list. For an error that isn't in this table, check [Errors from the Agent Proxy](#errors-from-the-agent-proxy).

The following table shows what to do for errors during setup:

| What you see | What to do |
| :- | :- |
| A 403 that says something is "not enabled for this organization" | Contact your Anthropic account team about the organization of the key. |
| `Proxy refused to open a tunnel: 403` in a session | One cause is that Anthropic refuses the proxy for your organization. Run `doctor` and read its `API:` line as [Agent Proxy heartbeats refused with status 401 or 403](#agent-proxy-heartbeats-refused-with-status-401-or-403) says. |
| `source IP is not in this environment's allowed_source_cidrs allowlist` | An organization admin who set the environment's [address list](#what-often-goes-wrong-with-an-agent-proxy) can add the refused machine's outbound address to it. That machine can be the proxy, an orchestrator, or a runner that registers directly. You can also contact your Anthropic account team to add it. |
| A certificate error or a timeout from the runners' network, or `reach the self-hosted agent proxy at` | See [Runners that fail to reach an Agent Proxy](#runners-that-fail-to-reach-an-agent-proxy). |
| A heartbeat refused with status 400 | Update the proxy, as [Update the Agent Proxy or replace its key](#update-the-agent-proxy-or-replace-its-key) says. |
| A 403 whose body starts with `request blocked: no rule allows host` | One cause is that the host isn't allowed in any bundle that applies to this session. If sessions should reach the host, [allow it in a bundle and check where the bundle applies](/docs/en/self-hosted-agent-proxy-setup#hosts-that-sessions-reach-through-the-agent-proxy). |
| `this host is served by a built-in integration` | For this session, the proxy refuses that host, and changing the bundle doesn't change that. For `github.com`, check the [Anthropic-managed git requirements](/docs/en/self-hosted-environments-deploy#turn-the-anthropic-git-proxy-on). If sessions still need the host, contact your Anthropic account team. |
| Repeated `agent_proxy_forward_complete` lines whose `http_status` is 401 | One cause is a bundle credential for `api.anthropic.com`, or that host in a bundle's allowed domains when the runner [registers directly](/docs/en/self-hosted-agent-proxy-deploy#register-a-runner-directly-with-anthropic). Remove that host from your bundles' credentials and allowed domains. |
| A request that uses a secret reference is refused | Check in order: `SELF_HOSTED_AGENT_PROXY_SECRETS_FILE` is set, the id is in the [secrets file](/docs/en/self-hosted-agent-proxy-credentials#secrets-file-entries), its value is there and not empty, and the host is in its `allowed_hosts`. Restart the proxy after you change the secrets file or a setting. A new `file:` value takes effect without a restart. |
| A host that your sessions call receives `secret:<id>` | Re-enter the credential with the **Use secret references from your self-hosted agent proxy** checkbox selected. |
| `agent_proxy_hook_failed` lines, and requests answered 503 | The request hook failed, and the line's `reason` field says how: `start`, `exit`, `response`, `timeout`, `busy`, `body`, `body_timeout`, `files`, or `canceled`. Run the hook on a sample request as [Test a request hook](/docs/en/self-hosted-agent-proxy-hooks#test-a-request-hook) says. |
| `agent_proxy_hook_missing` at start | The proxy found no `request` file in the hooks folder, or found no folder, and runs without a request hook. Install and read the hook, as [Install a request hook](/docs/en/self-hosted-agent-proxy-hooks#install-a-request-hook) says. Then restart the proxy. |
| `secret config: entry <n> of <m> (ids sorted)` at start | Fix that entry of the secrets file, counting entries in id order, then restart the proxy. |
| CA errors such as `not a CA`, `lacks a subject key identifier`, `omits CertSign`, `the CA's key must be RSA`, or `combined CA PEM` | Follow [Replace the serving CA of the Agent Proxy](#replace-the-serving-ca-of-the-agent-proxy), but use only the two new `interception-ca` files. |
| A runner exits at start with an error about its Agent Proxy URL | Fix the URL that the `spawn-runner` hook or the runner's image passes: it must start with `https://` and omit any user name or password. Also remove `--proxy-authorization-command` and `--proxy-authorization-file`, which can't be combined with an Agent Proxy URL, and meet the [runner requirements](/docs/en/self-hosted-agent-proxy-setup#runner-requirements-behind-the-agent-proxy). |
| `Required update to continue:` in a message that names the agent proxy | For runners behind a running proxy, [update the proxy, then the runners](#update-the-agent-proxy-or-replace-its-key). For other runners, [follow the update steps](/docs/en/self-hosted-agent-proxy-setup#issue-and-place-the-agent-proxy-key). |
| Sessions stay queued, and the runner's log has a `[runner:error]` line that says to remove `--agent-proxy-url` | Contact your Anthropic account team. |

## Next steps

* [Deploy the Agent Proxy to production](/docs/en/self-hosted-agent-proxy-deploy): runner registration, paths around the proxy, git and GitHub limits, and Kubernetes
* [Set up the self-hosted Agent Proxy](/docs/en/self-hosted-agent-proxy-setup): prerequisites, the setup steps, and pointing runners at the proxy
* [Agent Proxy reference](/docs/en/self-hosted-agent-proxy-reference): settings, exit statuses, files, ports, and refused address ranges