# Verify session identity in self-hosted environments
Source: https://code.claude.com/docs/en/self-hosted-environments-identity

Verify the CLAUDE_CODE_SESSION_ACCESS_TOKEN JWT so services on your network can trust requests from sessions in your self-hosted environment.

> [!NOTE]
>
> Self-hosted environments are in public beta on Team and Enterprise plans; an [Owner](/docs/en/cloud-environments#organization-shared-environments) enables them by turning on **Allow self-hosted environments** on the [**Cloud environments** admin page](https://claude.ai/admin-settings/cloud-environments). This page covers session identity verification; see the [quickstart](/docs/en/self-hosted-environments-quickstart) for setup and [Deploy to production](/docs/en/self-hosted-environments-deploy) for the fleet recipes.

A [self-hosted environment](/docs/en/self-hosted-environments) lets Claude Code [cloud sessions](/docs/en/claude-code-on-the-web) run on infrastructure you operate instead of on Anthropic's. Because the session runs inside your network, Claude can call your internal services directly. Those services need a way to confirm that a request came from a Claude Code session in your environment, and to identify the user or service identity that created that session.

Every session in a self-hosted environment receives a signed JSON Web Token (JWT) in the `CLAUDE_CODE_SESSION_ACCESS_TOKEN` environment variable. A session presents the token like any bearer credential; for example, a script Claude runs can call your service with `curl -H "Authorization: Bearer $CLAUDE_CODE_SESSION_ACCESS_TOKEN"`. Anthropic signs the token and publishes the verification keys at a public JWKS endpoint. Your services fetch those keys, verify the signature, and read the claims to decide what access to grant.

> [!NOTE]
>
> By default, a session behind a [self-hosted Agent Proxy](/docs/en/self-hosted-agent-proxy) gets a token that works only through the proxy, so your services can't verify it. To verify session tokens, [register the runner directly](/docs/en/self-hosted-agent-proxy-deploy#register-a-runner-directly-with-anthropic).

## The session token

Before you write verification code, know what the token establishes and the shape your JWT library will see.

### What the token proves

A valid token establishes some facts and deliberately not others:

* **Proves**: Anthropic issued the token for a specific session in a specific environment, and how the session was created: by a user in your organization, or by your organization's service identity, which is how [Claude Tag channel sessions](https://claude.com/docs/claude-tag/concepts/agent-identity) start
* **Doesn't prove**: which process on the runner host presents it. The token sits in an environment variable inside the session, so any code Claude runs, and any tool or MCP server the session starts, can read and present it.

Two consequences for your services:

* Verify the `aud` claim against your environment ID, the `ccpool_...` value shown with your environment on the [**Cloud environments** admin page](https://claude.ai/admin-settings/cloud-environments), to reject tokens issued to any other organization's environment.
* Scope credentials you derive from the token to what a single coding session should be able to do, not to everything the session's creator can do. See [Scope derived credentials](#scope-derived-credentials).

### Token format

The value of `CLAUDE_CODE_SESSION_ACCESS_TOKEN` has an `sk-ant-cc-` prefix followed by a standard three-part JWT:

```text theme={null}
sk-ant-cc-<base64url header>.<base64url payload>.<base64url signature>
```

Strip the prefix before passing the value to a JWT library. Tokens issued to Anthropic-hosted cloud sessions carry an `sk-ant-si-` prefix instead and are signed by a different key set, so reject any value that doesn't start with `sk-ant-cc-`.

In the token header, the `alg` field names the signature algorithm, such as `ES256` for ECDSA on the P-256 curve with SHA-256. The `kid` field identifies which key in the JSON Web Key Set (JWKS) signed the token.

## Verify the token

Verification runs in one of two places. Services on your network verify the token cryptographically against Anthropic's published keys, and wrapper scripts inside the session can use the runner binary's built-in decoder instead.

### Verify the token from your service

Anthropic publishes the verification keys at a public, unauthenticated endpoint:

```text theme={null}
https://api.anthropic.com/v1/code/.well-known/jwks.json
```

The response is a standard [JSON Web Key Set](https://www.rfc-editor.org/rfc/rfc7517). Anthropic rotates the signing keys periodically, and keys from before a rotation remain in the set long enough that tokens they signed continue to verify, so don't pin a single key. The endpoint sets `Cache-Control: public, max-age=300`, so caching the key set and refetching every five minutes is safe.

Verify each incoming token against these checks:

**1. Check the prefix**

Reject the value if it doesn't start with `sk-ant-cc-`, then remove that prefix. The remainder is a standard compact JWT.

**2. Verify the signature**

Reject tokens whose `alg` header isn't ES256, ES384, or ES512. Fetch the JWKS and verify the signature with the key whose `kid` matches the token header. If a token arrives with a `kid` that isn't in your cached key set, refetch the JWKS once before rejecting it. After a rotation, new tokens are signed with a key your cached set doesn't have yet.

**3. Verify the issuer**

Reject the token if `iss` is not exactly `ccr`.

**4. Verify the audience against your environment**

The `aud` claim is an array. Reject the token unless it contains your environment ID, which has the form `ccpool_...`. The environment ID is shown in your environment's detail dialog on the [**Cloud environments** admin page](https://claude.ai/admin-settings/cloud-environments), and appears as the `ccr:pool_id` claim in any of the environment's session tokens. This check is what scopes the token to your environment and rejects tokens issued to other organizations.

**5. Verify the role**

Reject the token if `ccr:role` is not exactly `session_worker`. Other tokens issued for self-hosted environments, such as environment secrets, runner tokens, and work orders, are signed by the same key set but carry different roles.

**6. Verify expiry**

Reject the token if `exp` is in the past. Anthropic issues session tokens with a four-hour lifetime by default and a maximum of eight hours. The runner refreshes the token before expiry and pushes the new value to the session, so subprocesses that Claude starts after a refresh inherit it. One session can therefore present several distinct valid tokens to your service over its lifetime.

**7. Read the identity**

The creating user's identity is in the `act` claim. `act.sub` is their Anthropic user ID in the prefixed form `user:<id>`, and `act.email`, when the creating surface recorded one, is their email address. Sessions your organization's service identity creates carry an `agent:` subject instead. Treat a session as user-created only when `act.sub` carries the `user:` prefix, rather than testing whether identity claims are absent.

See the [claims reference](#claims-reference) for the full structure and the flat duplicate claims.

The checks map directly onto standard JWT libraries. The examples below implement the full sequence in Node.js with [`jose`](https://www.npmjs.com/package/jose), which handles JWKS fetching, caching, and `kid` selection, and in Python with [`PyJWT`](https://pyjwt.readthedocs.io/) and its built-in JWKS client.

> [tab] Node.js (jose)
>
> ```typescript theme={null}
> import { createRemoteJWKSet, jwtVerify } from "jose";
>
> const JWKS = createRemoteJWKSet(
>   new URL("https://api.anthropic.com/v1/code/.well-known/jwks.json")
> );
>
> const PREFIX = "sk-ant-cc-";
> const EXPECTED_POOL_ID = "ccpool_...";
>
> export async function verifySessionToken(raw: string) {
>   if (!raw.startsWith(PREFIX)) {
>     throw new Error("not a self-hosted runner session token");
>   }
>   const jwt = raw.slice(PREFIX.length);
>
>   const { payload } = await jwtVerify(jwt, JWKS, {
>     issuer: "ccr",
>     audience: EXPECTED_POOL_ID,
>     algorithms: ["ES256", "ES384", "ES512"],
>   });
>
>   if (payload["ccr:role"] !== "session_worker") {
>     throw new Error("token is not a session_worker token");
>   }
>
>   const act = payload.act as { email?: string; sub?: string };
>   return {
>     sessionId: payload["ccr:session_id"] as string,
>     poolId: payload["ccr:pool_id"] as string,
>     orgId: payload["ccr:org_id"] as string,
>     creatorEmail: act?.email,
>     creatorSub: act?.sub,
>   };
> }
> ```

> [tab] Python (PyJWT)
>
> ```python theme={null}
> import jwt
> from jwt import PyJWKClient
>
> JWKS_URL = "https://api.anthropic.com/v1/code/.well-known/jwks.json"
> PREFIX = "sk-ant-cc-"
> EXPECTED_POOL_ID = "ccpool_..."
>
> jwks = PyJWKClient(JWKS_URL)
>
>
> def verify_session_token(raw: str) -> dict:
>     if not raw.startswith(PREFIX):
>         raise ValueError("not a self-hosted runner session token")
>     token = raw.removeprefix(PREFIX)
>
>     signing_key = jwks.get_signing_key_from_jwt(token)
>     payload = jwt.decode(
>         token,
>         signing_key.key,
>         algorithms=["ES256", "ES384", "ES512"],
>         issuer="ccr",
>         audience=EXPECTED_POOL_ID,
>     )
>
>     if payload.get("ccr:role") != "session_worker":
>         raise ValueError("token is not a session_worker token")
>
>     act = payload.get("act") or {}
>     return {
>         "session_id": payload["ccr:session_id"],
>         "pool_id": payload["ccr:pool_id"],
>         "org_id": payload["ccr:org_id"],
>         "creator_email": act.get("email"),
>         "creator_sub": act.get("sub"),
>     }
> ```

### Verify the token inside the session

[Wrapper scripts](/docs/en/self-hosted-environments-configuration#wrapper-scripts) run inside the session, before Claude starts. Instead of calling a JWT library, they can run the runner binary's `self-hosted-runner decode-token` subcommand. The subcommand reads the token from a positional argument, from `CLAUDE_CODE_SESSION_ACCESS_TOKEN`, or from piped stdin, in that order, then strips the prefix, verifies the signature against the JWKS endpoint, checks expiry, and prints the claims as JSON. The subcommand performs the signature and expiry checks only; it doesn't check `iss`, `aud`, or `ccr:role`. When your wrapper's auth decision depends on those claims, read them from the printed JSON and compare them explicitly.

This command extracts the creator identity, preferring the email address, then the creator's `act.sub` subject, `user:<id>` or `agent:<id>`:

```bash theme={null}
"$CLAUDE_RUNNER_CLAUDE_BIN" self-hosted-runner decode-token | jq -re '.act.email // .act.sub'
```

Wrappers receive the absolute path to the runner's own binary in `CLAUDE_RUNNER_CLAUDE_BIN`; use that path rather than a PATH-resolved `claude` so the decode runs on the same binary the runner itself uses.

Use `jq -re` rather than `jq -r` so a missing claim causes a non-zero exit. With `-r` alone, a missing claim prints the literal string `null` and exits zero, which silently passes a bad value downstream.

If `decode-token` can't fetch the keys from the JWKS endpoint or can't verify the token, it prints the reason to stderr, prints no claims, and exits with code 1. Pass `--no-verify` to `decode-token` only for offline inspection where the JWKS endpoint is unreachable.

## Claims reference

Read identity from the `ccr:*` namespace and the `act` chain; the flat `account_email`, `organization_uuid`, and `account_uuid` claims are backward-compatibility duplicates that may be removed. Sessions your organization's service identity creates carry an `agent:` subject in `act.sub` and omit `act.email`, `ccr:account_id`, `account_email`, and `account_uuid`.

The two email claims are optional for user-created sessions too. Anthropic records them at session creation only when the creating request's credentials carry an email, and a session dispatched from the CLI can lack both. Key identity on `act.sub` or `ccr:account_id` rather than on email. Tokens can also carry additional claims beyond this table; ignore claims you don't recognize. The table below lists the session token claims relevant to verification.

| Claim | Type | Description |
| :- | :- | :- |
| `iss` | string | Always `ccr`. |
| `sub` | string | `ccr:session:<session_id>`. |
| `aud` | array of strings | Always contains `anthropic-api`. For sessions in self-hosted environments the array also contains your environment ID, such as `ccpool_...`. Verify the environment ID, not `anthropic-api`. |
| `exp` | number | Expiry as a Unix timestamp. Four-hour default lifetime, eight-hour maximum. |
| `iat` | number | Issued-at as a Unix timestamp. |
| `jti` | string | Unique token identifier. |
| `ccr:role` | string | Always `session_worker` for session tokens. |
| `ccr:session_id` | string | The session ID in `cse_...` form. Same value as the suffix of `sub`, and the same string as [`CLAUDE_CODE_REMOTE_SESSION_ID`](/docs/en/self-hosted-environments-configuration#wrapper-scripts). To match it to the `CLAUDE_RUNNER_SESSION_ID` that [lifecycle hooks](/docs/en/self-hosted-environments-configuration#lifecycle-hooks) receive, replace the `cse_` prefix with `session_`. |
| `ccr:pool_id` | string | Your environment ID. Same value that appears in `aud`. |
| `ccr:org_id` | string | Your Anthropic organization ID. |
| `ccr:account_id` | string | The creating user's Anthropic account ID: the value of `act.sub` without the `user:` prefix, a tagged `user_...` ID. The same value the [spawn-runner hook](/docs/en/self-hosted-environments-configuration#the-spawn-runner-hook)'s `CLAUDE_RUNNER_ACCOUNT_ID` carries and [`--lock-to-account`](/docs/en/self-hosted-environments-reference#runner-cli-flags) accepts, so the three compare as equal strings. |
| `account_email` | string | Duplicate of `act.email`; absent whenever `act.email` is. |
| `organization_uuid` | string | Your Anthropic organization UUID. |
| `account_uuid` | string | The creating user's Anthropic account UUID. |
| `act` | object | [RFC 8693](https://www.rfc-editor.org/rfc/rfc8693) delegation chain. See [The `act` chain](#the-act-chain). |

### The `act` chain

The `act` claim records the full delegation path from the user or service identity that created the session down to the [environment](/docs/en/self-hosted-environments#key-concepts) whose secret admitted the runner, and the identity that created that secret. The creator is the outermost actor, so `act.sub` identifies them directly.

| Path | Description |
| :- | :- |
| `act.sub` | The creating user's Anthropic user ID, in the form `user:<id>`, or `agent:<id>` when your organization's service identity created the session. |
| `act.email` | The creating user's email address, when one was recorded at session creation. Don't require it; key on `act.sub`. |
| `act.attested_by` | Reserved for the upstream identity provider's attestation for the creating user. Expect it to be absent, and don't depend on it. Key on `act.sub`. If you need an address, read `act.email` when it's present. |
| `act.act` | The runner that spawned the session. `act.act.sub` is `ccr:runner:<runner_id>`. |
| `act.act.act` | The environment. `act.act.act.sub` is `ccr:pool:<pool_id>`. |
| `act.act.act.act` | The identity that created the environment secret the runner registered with. The chain ends here. |

## Scope derived credentials

The session token identifies the user or service identity that created the session, but don't treat it as equivalent to that creator logging in directly. The token sits in an environment variable inside the session, so any code Claude runs, and any tool or MCP server the session starts, can read and present it.

Verification is also offline: a token that verifies against the JWKS stays valid until its `exp`, whatever has happened to the session since, and Anthropic doesn't publish a revocation feed for session tokens. Bound anything you derive from the token accordingly.

When your service exchanges the token for internal credentials, issue credentials scoped to what one coding session should reach:

* **Limit capabilities**: grant read and write access to the resources the session needs for coding tasks, not administrative capabilities the creator holds elsewhere.
* **Limit lifetime**: bound derived credentials to the token's `exp`, or shorter.
* **Audit as the session**: record the `ccr:session_id` and `jti` alongside the creator identity so you can trace actions back to a specific session.

## Related environment variables

The creator identity also appears in plain environment variables on two surfaces that never verify the token:

* **The [`spawn-runner` hook](/docs/en/self-hosted-environments-configuration#the-spawn-runner-hook), on the orchestrator**: the hook runs before any runner exists for a queued session and receives the creator identity in variables such as `CLAUDE_RUNNER_ACCOUNT_EMAIL` and `CLAUDE_RUNNER_ACCOUNT_ID`. The orchestrator reads them from the work order, the signed single-use token that authorizes spawning one runner, without verifying the work order's signature itself; the claims are trusted because the work order arrives over the orchestrator's connection to Anthropic, which the environment secret authenticates.
* **[Wrapper scripts](/docs/en/self-hosted-environments-configuration#wrapper-scripts), inside the session**: wrappers receive `CCR_SESSION_ACCOUNT_EMAIL`, the creator's email pre-extracted from the token without signature verification. The variable is suitable for labelling, such as commit trailers, not for auth decisions.

Use the plain variables for orchestrator-side decisions such as selecting a machine image. Use `CLAUDE_CODE_SESSION_ACCESS_TOKEN` when a downstream service needs independent cryptographic proof rather than trusting the runner's environment.

## What's next

* [Self-hosted environments](/docs/en/self-hosted-environments): the environment, runner, and session model; the [quickstart](/docs/en/self-hosted-environments-quickstart) and [Deploy to production](/docs/en/self-hosted-environments-deploy) hold setup and operations
* [Customize sessions](/docs/en/self-hosted-environments-configuration): wrapper scripts that consume the token, and the `spawn-runner` hook
* [Reference](/docs/en/self-hosted-environments-reference): CLI flags, environment variables, and metrics