# Customize your status line
Source: https://code.claude.com/docs/en/statusline

Configure a custom status bar to monitor context window usage, costs, and git status in Claude Code

The status line is a customizable bar at the bottom of Claude Code that runs any shell script you configure. It receives JSON session data on stdin and displays whatever your script prints, giving you a persistent, at-a-glance view of context usage, costs, git status, or anything else you want to track.

Status lines are useful when you:

* Want to monitor context window usage as you work
* Need to track session costs
* Work across multiple sessions and need to distinguish them
* Want git branch and status always visible

The status line renders in its own row above the built-in footer badges and doesn't replace them. With a custom status line configured, Claude Code stops showing some footer hints, such as `? for shortcuts` and the `hold space to speak` [voice dictation](/docs/en/voice-dictation) hint. To add clickable link badges to the footer when an ID appears in the conversation, without writing a script, configure [`footerLinksRegexes`](/docs/en/settings-reference#footerlinksregexes) instead.

Here's an example of a [multi-line status line](#display-multiple-lines) that displays git info on the first line and a color-coded context bar on the second.

![A multi-line status line showing model name, directory, git branch on the first line, and a context usage progress bar with cost and duration on the second line](https://mintcdn.com/claude-code/DEDiQLmRznKLGtmF/images/statusline-multiline.png?fit=max\&auto=format\&n=DEDiQLmRznKLGtmF\&q=85\&s=2238cb200c8dfb9b9f8c83ef0f82fcf9)

This page walks through [setting up a basic status line](#set-up-a-status-line), explains [how the data flows](#how-status-lines-work) from Claude Code to your script, lists [all the fields you can display](#available-data), and provides [ready-to-use examples](#examples) for common patterns like git status, cost tracking, and progress bars.

## Set up a status line

Use the [`/statusline` command](#use-the-%2Fstatusline-command) to have Claude Code generate a script for you, or [manually create a script](#manually-configure-a-status-line) and add it to your settings.

### Use the /statusline command

The `/statusline` command accepts natural language instructions describing what you want displayed. Claude Code generates a script file in `~/.claude/` and updates your settings automatically:

```text theme={null}
/statusline show model name and context percentage with a progress bar
```

Approve the file edit prompts if Claude Code asks for permission during setup.

### Manually configure a status line

Add a `statusLine` field to your user settings (`~/.claude/settings.json`, where `~` is your home directory) or [project settings](/docs/en/settings#where-settings-live). Set `type` to `"command"` and point `command` to a script path or an inline shell command. For a full walkthrough of creating a script, see [Build a status line step by step](#build-a-status-line-step-by-step).

```json theme={null}
{
  "statusLine": {
    "type": "command",
    "command": "~/.claude/statusline.sh",
    "padding": 2
  }
}
```

The `command` field runs in a shell, so you can also use inline commands instead of a script file. This example uses `jq` to parse the JSON input and display the model name and context percentage:

```json theme={null}
{
  "statusLine": {
    "type": "command",
    "command": "jq -r '\"[\\(.model.display_name)] \\(.context_window.used_percentage // 0)% context\"'"
  }
}
```

The optional `padding` field adds extra horizontal spacing (in characters) to the status line content. Defaults to `0`. This padding is in addition to the interface's built-in spacing, so it controls relative indentation rather than absolute distance from the terminal edge.

The optional `refreshInterval` field re-runs your command every N seconds in addition to the [event-driven updates](#how-status-lines-work). The minimum is `1`. Set this when your status line shows time-based data such as a clock, or when background subagents change git state while the main session is idle. Leave it unset to run only on events.

The optional `hideVimModeIndicator` field suppresses the built-in `-- INSERT --` text below the prompt. Set this to `true` when your script renders [`vim.mode`](#available-data) itself, so the mode is not shown twice.

### Disable the status line

Run `/statusline` and ask it to remove or clear your status line (for example, `/statusline delete`, `/statusline clear`, `/statusline remove it`). You can also manually delete the `statusLine` field from your settings.json.

## Build a status line step by step

This walkthrough shows what `/statusline` sets up for you by manually creating a status line that displays the current model, working directory, and context window usage percentage.

> [!NOTE]
>
> Running [`/statusline`](#use-the-%2Fstatusline-command) with a description of what you want configures all of this for you automatically.

These examples use Bash scripts, which work on macOS and Linux. On Windows, see [Windows configuration](#windows-configuration) for PowerShell and Git Bash examples.

![A status line showing model name, directory, and context percentage](https://mintcdn.com/claude-code/DEDiQLmRznKLGtmF/images/statusline-quickstart.png?fit=max\&auto=format\&n=DEDiQLmRznKLGtmF\&q=85\&s=4af036518bac34ca5af6e79cce14077d)

**1. Create a script that reads JSON and prints output**

Claude Code sends JSON data to your script via stdin. This script uses [`jq`](https://jqlang.org/), a command-line JSON parser you may need to install, to extract the model name, directory, and context percentage, then prints a formatted line.

Save this to `~/.claude/statusline.sh` (where `~` is your home directory, such as `/Users/username` on macOS or `/home/username` on Linux):

```bash theme={null}
#!/bin/bash
# Read JSON data that Claude Code sends to stdin
input=$(cat)

# Extract fields using jq
MODEL=$(echo "$input" | jq -r '.model.display_name')
DIR=$(echo "$input" | jq -r '.workspace.current_dir')
# The "// 0" provides a fallback if the field is null
PCT=$(echo "$input" | jq -r '.context_window.used_percentage // 0' | cut -d. -f1)

# Output the status line - ${DIR##*/} extracts just the folder name
echo "[$MODEL] 📁 ${DIR##*/} | ${PCT}% context"
```

**2. Make it executable**

Mark the script as executable so your shell can run it:

```bash theme={null}
chmod +x ~/.claude/statusline.sh
```

**3. Add to settings**

Tell Claude Code to run your script as the status line. Add this configuration to `~/.claude/settings.json`, which sets `type` to `"command"` (meaning "run this shell command") and points `command` to your script:

```json theme={null}
{
  "statusLine": {
    "type": "command",
    "command": "~/.claude/statusline.sh"
  }
}
```

Your status line appears at the bottom of the interface. Claude Code reloads settings automatically and runs your script as soon as you save the file.

## How status lines work

Claude Code runs your script with [JSON session data](#available-data) on stdin and displays whatever the script prints to stdout.

> [!NOTE]
>
> The status line runs locally and does not consume API tokens. It temporarily hides during certain UI interactions, including the help menu and permission prompts.

### When the status line updates

Your status line script runs once when a session starts, including when you resume one. After that, Claude Code runs it again on update triggers such as these:

* A new assistant message arrives
* `/compact` finishes
* The permission mode changes
* Vim mode toggles
* You change the `command` in your `statusLine` settings
* A [`refreshInterval`](#manually-configure-a-status-line) timer elapses, if you set one
* A [rate-limit window](#rate-limit-usage) in the data your script last received reaches its `resets_at` time
* A warm [prompt cache](#prompt-cache-fields) in the data your script last received reaches its `expires_at` time

Claude Code debounces updates at 300ms, so rapid changes batch together and your script runs once after the changes stop. A change to the `command` itself skips the debounce: Claude Code runs the new command right away. If a new update triggers while your script is still running, Claude Code cancels the in-flight script. If you edit your script, the changes appear the next time an update trigger re-runs it.

The event-driven triggers can go quiet when the main session is idle, for example while a coordinator waits on background subagents. To keep time-based or externally-sourced segments current during idle periods, set [`refreshInterval`](#manually-configure-a-status-line) to also re-run the command on a fixed timer.

### What your script can output

Your script can print more than a single line of plain text:

* **Multiple lines**: each `echo` or `print` statement displays as a separate row. See the [multi-line example](#display-multiple-lines).
* **Colors**: use [ANSI escape codes](https://en.wikipedia.org/wiki/ANSI_escape_code#Colors) like `\033[32m` for green (terminal must support them). See the [git status example](#git-status-with-colors).
* **Links**: use [OSC 8 escape sequences](https://en.wikipedia.org/wiki/ANSI_escape_code#OSC) to make text clickable (Cmd+click on macOS, Ctrl+click on Windows/Linux). Requires a terminal that supports hyperlinks like iTerm2, Kitty, or WezTerm. See the [clickable links example](#clickable-links).

### Size output to the terminal

To fit your status line to the terminal, read the size that Claude Code passes to your script. Claude Code puts the width in the `COLUMNS` environment variable and the height in `LINES`, and updates both each time it [runs your script](#when-the-status-line-updates). Calls that ask the terminal directly, such as `stty size`, can fail because your script isn't connected to the terminal.

To keep a line from being cut off with `…`, make it at least four columns narrower than the terminal. Those four columns leave room for the spacing Claude Code adds on each side.

This Bash example subtracts those four columns from the terminal width:

```bash theme={null}
max_width=$((COLUMNS - 4))
```

In an 80-column terminal, `max_width` is 76. If you set [`padding`](#manually-configure-a-status-line), also subtract twice its value from `max_width`.

When you measure a line, count an emoji such as 📁 as two columns.

## Available data

Claude Code sends the following JSON fields to your script via stdin:

| Field | Description |
| - | - |
| `model.id`, `model.display_name` | Current model identifier and display name |
| `cwd`, `workspace.current_dir` | Current working directory. Both fields contain the same value; `workspace.current_dir` is preferred for consistency with `workspace.project_dir`. |
| `workspace.project_dir` | Directory where Claude Code was launched, which may differ from `cwd` if the working directory changes during a session |
| `workspace.added_dirs` | Additional directories added via `/add-dir` or `--add-dir`. Empty array if none have been added |
| `workspace.git_worktree` | Git worktree name when the current directory is inside a linked worktree created with `git worktree add`. Absent in the main working tree. Populated for any git worktree, unlike `worktree.*`, which is present only while the session is in a [worktree session](/docs/en/worktrees) |
| `workspace.repo.host`, `workspace.repo.owner`, `workspace.repo.name` | Repository identity parsed from the `origin` remote, for example, `"github.com"`, `"anthropics"`, `"claude-code"`. Absent outside a git repository or when no `origin` remote is configured. For a gitlab.com project nested in subgroups, `owner` is the full namespace path with slashes, such as `"group/subgroup"` |
| `cost.total_cost_usd` | Estimated session cost in USD, computed client-side at list price unless a [`modelPricing`](/docs/en/settings-reference#modelpricing) table is in effect. May differ from your actual bill. Resets to \$0 when `/clear` starts a new session |
| `cost.total_duration_ms` | Total wall-clock time the session has been running, in milliseconds. Accumulates across resumes and doesn't include time while the session isn't running |
| `cost.total_api_duration_ms` | Total time spent waiting for API responses in milliseconds |
| `cost.total_lines_added`, `cost.total_lines_removed` | Lines of code changed |
| `context_window.total_input_tokens`, `context_window.total_output_tokens` | Token counts currently in the context window, from the most recent API response. Input includes cache reads and writes |
| `context_window.context_window_size` | Maximum context window size in tokens |
| `context_window.used_percentage` | Pre-calculated percentage of context used, described in [context window fields](#context-window-fields) |
| `context_window.remaining_percentage` | `100` minus `used_percentage` |
| `context_window.current_usage` | Token counts from the last API call, described in [context window fields](#context-window-fields) |
| `exceeds_200k_tokens` | Whether the total token count (input, cache, and output tokens combined) from the most recent API response exceeds 200k. This is a fixed threshold regardless of actual context window size. |
| `fast_mode` | Whether [fast mode](/docs/en/fast-mode) is enabled for the session |
| `effort.level` | Reasoning effort level set for the session (`low`, `medium`, `high`, `xhigh`, or `max`), not one that a skill, a subagent, or `ultrathink` set. If you set a level the model doesn't support, this shows the level Claude Code ran instead. A level you change shows here even before it [starts](/docs/en/model-config#when-a-new-effort-level-starts). With a level in `CLAUDE_CODE_EFFORT_LEVEL`, this shows that level. Absent when the current model does not support the effort parameter |
| `thinking.enabled` | Whether extended thinking is enabled for the session |
| `rate_limits.five_hour.used_percentage`, `rate_limits.seven_day.used_percentage` | Percentage of the 5-hour or 7-day rate limit consumed, from 0 to 100 |
| `rate_limits.five_hour.resets_at`, `rate_limits.seven_day.resets_at` | Unix epoch seconds when the 5-hour or 7-day rate limit window resets |
| `rate_limits.spend_limit.used_percentage`, `rate_limits.spend_limit.resets_at` | Behind a Claude apps gateway, how much of your spend limit you have used and when its period resets. See [spend limit fields](#spend-limit-fields). Requires Claude Code v2.1.251 or later |
| `rate_limits.spend_limit.used_usd`, `rate_limits.spend_limit.limit_usd`, `rate_limits.spend_limit.period` | Your estimated spend and your limit in US dollars, and the limit's period. These fields can be absent. See [spend limit fields](#spend-limit-fields). Requires v2.1.284 or later on both Claude Code and the gateway |
| `prompt_cache` | The session's [prompt cache](/docs/en/prompt-caching) statistics for the main conversation: hit ratio, misses, and whether the cache is warm. See [prompt cache fields](#prompt-cache-fields) for every field. Absent until the main conversation's first API response. Requires Claude Code v2.1.251 or later |
| `session_id` | Unique session identifier |
| `session_name` | Session name. Uses the custom name set with the `--name` flag or `/rename` when one exists, otherwise the AI-generated session title. The [default display name](/docs/en/sessions#name-your-sessions), such as `my-app-3f`, doesn't populate this field. Absent when the session has neither a custom name nor an AI-generated title |
| `prompt_id` | UUID identifying the user prompt currently being processed. Matches the [`prompt.id` attribute on OpenTelemetry events](/docs/en/monitoring-usage#event-correlation-attributes). Absent until the first user input |
| `transcript_path` | Path to conversation transcript file |
| `version` | Claude Code version |
| `output_style.name` | Name of the current output style |
| `vim.mode` | Current vim mode (`NORMAL`, `INSERT`, `VISUAL`, or `VISUAL LINE`) when [vim mode](/docs/en/interactive-mode#vim-editor-mode) is enabled |
| `agent.name` | Agent name when running with the `--agent` flag or agent settings configured |
| `pr.number`, `pr.url` | Open pull request for the current branch. Mirrors the PR badge in the footer. In a repository with a GitLab remote, Claude Code fills these fields from the branch's open [merge request](/docs/en/interactive-mode#gitlab-merge-requests) instead, so `pr.number` is the merge request number. Merge request data requires Claude Code v2.1.234 or later. Absent when not in a git repository, until a pull request or merge request is found, or once it merges or closes |
| `pr.review_state` | Review status of the open PR: `approved`, `pending`, `changes_requested`, or `draft`. May be independently absent even when `pr` is present |
| `pr.kind` | `mr` when `pr` describes a [GitLab merge request](/docs/en/interactive-mode#gitlab-merge-requests). Absent for GitHub pull requests. For a merge request, Claude Code sets `review_state` to `approved` when GitLab reports it mergeable, `pending` for any other open state, and `draft` for a draft. Requires Claude Code v2.1.234 or later |
| `worktree.name` | Name of the active worktree. Present only while the session is in a [worktree session](/docs/en/worktrees) |
| `worktree.path` | Absolute path to the worktree directory |
| `worktree.branch` | Git branch name for the worktree (for example, `"worktree-my-feature"`). Absent for hook-based worktrees |
| `worktree.original_cwd` | The directory Claude was in before entering the worktree |
| `worktree.original_branch` | Git branch checked out before entering the worktree. Absent for hook-based worktrees |

> [accordion] Full JSON schema
>
> Your status line command receives this JSON structure via stdin:
>
> ```json theme={null}
> {
>   "cwd": "/current/working/directory",
>   "session_id": "abc123...",
>   "session_name": "my-session",
>   "prompt_id": "550e8400-e29b-41d4-a716-446655440000",
>   "transcript_path": "/path/to/transcript.jsonl",
>   "model": {
>     "id": "claude-opus-5-5",
>     "display_name": "Opus"
>   },
>   "workspace": {
>     "current_dir": "/current/working/directory",
>     "project_dir": "/original/project/directory",
>     "added_dirs": [],
>     "git_worktree": "feature-xyz",
>     "repo": {
>       "host": "github.com",
>       "owner": "anthropics",
>       "name": "claude-code"
>     }
>   },
>   "version": "2.1.90",
>   "output_style": {
>     "name": "default"
>   },
>   "cost": {
>     "total_cost_usd": 0.01234,
>     "total_duration_ms": 45000,
>     "total_api_duration_ms": 2300,
>     "total_lines_added": 156,
>     "total_lines_removed": 23
>   },
>   "context_window": {
>     "total_input_tokens": 15500,
>     "total_output_tokens": 1200,
>     "context_window_size": 200000,
>     "used_percentage": 8,
>     "remaining_percentage": 92,
>     "current_usage": {
>       "input_tokens": 8500,
>       "output_tokens": 1200,
>       "cache_creation_input_tokens": 5000,
>       "cache_read_input_tokens": 2000
>     }
>   },
>   "exceeds_200k_tokens": false,
>   "prompt_cache": {
>     "warm": true,
>     "caching_observed": true,
>     "ttl": "1h",
>     "expires_at": 1738429200,
>     "requests": 14,
>     "misses": 2,
>     "expected_rebuilds": 1,
>     "hit_ratio": 0.91,
>     "cache_write_tokens": 352000,
>     "miss_recache_tokens": 310200,
>     "last_miss_at": 1738425230,
>     "last_miss_cause": {
>       "causes": ["tools_changed"],
>       "tools_added": 2,
>       "tools_removed": 0
>     },
>     "miss_causes": {
>       "tools_changed": 2
>     },
>     "recache_tokens_if_cold": 45000
>   },
>   "fast_mode": false,
>   "effort": {
>     "level": "high"
>   },
>   "thinking": {
>     "enabled": true
>   },
>   "rate_limits": {
>     "five_hour": {
>       "used_percentage": 23.5,
>       "resets_at": 1738425600
>     },
>     "seven_day": {
>       "used_percentage": 41.2,
>       "resets_at": 1738857600
>     },
>     "spend_limit": {
>       "used_percentage": 62.8,
>       "resets_at": 1740787200,
>       "used_usd": 314.12,
>       "limit_usd": 500,
>       "period": "monthly"
>     }
>   },
>   "vim": {
>     "mode": "NORMAL"
>   },
>   "agent": {
>     "name": "security-reviewer"
>   },
>   "pr": {
>     "number": 1234,
>     "url": "https://github.com/anthropics/claude-code/pull/1234",
>     "review_state": "pending"
>   },
>   "worktree": {
>     "name": "my-feature",
>     "path": "/path/to/.claude/worktrees/my-feature",
>     "branch": "worktree-my-feature",
>     "original_cwd": "/path/to/project",
>     "original_branch": "main"
>   }
> }
> ```
>
> **Fields that may be absent** (not present in JSON):
>
> * `session_name`: appears when a custom name has been set with `--name` or `/rename`, or once an AI-generated session title exists. The default display name, such as `my-app-3f`, doesn't populate it
> * `prompt_id`: appears only after the first user input
> * `workspace.git_worktree`: appears only when the current directory is inside a linked git worktree
> * `workspace.repo`: appears only inside a git repository with an `origin` remote configured
> * `effort`: appears only when the current model supports the reasoning effort parameter
> * `vim`: appears only when vim mode is enabled
> * `agent`: appears only when running with the `--agent` flag or agent settings configured
> * `pr`: appears only while an open PR or GitLab merge request is found for the current branch, and is removed once it merges or closes. `pr.review_state` and `pr.kind` may be independently absent
> * `worktree`: appears only while the session is in a [worktree session](/docs/en/worktrees). When present, `branch` and `original_branch` may also be absent for hook-based worktrees
> * `rate_limits`: appears only for claude.ai Pro, Max, and Ultra subscribers, or behind a Claude apps gateway that sets a spend limit for you. Even then, it appears only after the first API response in the session. Each window (`five_hour`, `seven_day`, `spend_limit`) may be independently absent, and Claude Code drops a window once its `resets_at` time passes. Use `jq -r '.rate_limits.five_hour.used_percentage // empty'` to handle absence gracefully.
> * `prompt_cache`: appears after the main conversation's first API response. See [prompt cache fields](#prompt-cache-fields)
>
> **Fields that may be `null`**:
>
> * `context_window.current_usage`: see [context window fields](#context-window-fields)
> * `context_window.used_percentage`, `context_window.remaining_percentage`: may be `null` early in the session
>
> Handle missing fields with conditional access and null values with fallback defaults in your scripts.

### Context window fields

The `context_window` object describes the live context window from the most recent API response.

* **Combined totals** (`total_input_tokens`, `total_output_tokens`): tokens currently in the context window. `total_input_tokens` is the sum of `input_tokens`, `cache_creation_input_tokens`, and `cache_read_input_tokens`; `total_output_tokens` is the output tokens from the most recent response. Both are `0` before the first API response.
* **Per-component usage** (`current_usage`): the same token counts broken out by category. Use this when you need cache hits separate from fresh input. `current_usage` is `null` until the conversation has an API response, and `null` or all zeros after `/compact` until the next API call. Treat both as empty.

The `current_usage` object contains:

* `input_tokens`: input tokens in current context
* `output_tokens`: output tokens generated
* `cache_creation_input_tokens`: tokens written to cache
* `cache_read_input_tokens`: tokens read from cache

For what the cache fields mean and how they're billed, see [check cache performance](/docs/en/prompt-caching#check-cache-performance).

In a local session, `used_percentage` is `total_input_tokens` as a percentage of your [auto-compact window](/docs/en/model-config#context-window-and-auto-compaction), or of `context_window_size` when auto-compact is off. To track usage against the model's full context window, calculate `total_input_tokens * 100 / context_window_size`. Before v2.1.336, `used_percentage` was a percentage of `context_window_size`.

### Spend limit fields

Behind a [Claude apps gateway with spend limits](/docs/en/claude-apps-gateway-spend-limits#usage-warnings-in-claude-code), the `rate_limits.spend_limit` object describes the spend limit that applies to you. It appears after the session's first API response and requires Claude Code v2.1.251 or later. Your script receives its fields on separate schedules:

* `used_percentage` and `resets_at`: come with every response, so they are present whenever `spend_limit` is. `used_percentage` runs from 0 to 100, or above 100 once you exceed the limit, and `resets_at` is the Unix epoch seconds when the limit's period resets.
* `used_usd`, `limit_usd`, and `period`: your estimated spend so far and your limit in US dollars, and the period the limit covers, one of `daily`, `weekly`, or `monthly`. The gateway [computes `used_usd` from token counts](/docs/en/claude-apps-gateway-spend-limits#how-requests-are-priced), so it's an estimate and not a billed amount. Claude Code reads them from the gateway in a separate request, about every five minutes while you send requests. The dollar amounts can be about five minutes older than `used_percentage`, so the two may briefly disagree. Requires v2.1.284 or later on both Claude Code and the gateway.

Treat `used_usd`, `limit_usd`, and `period` as optional even when `spend_limit` is present, because your script receives the percentage before them. Read each with a fallback in your script, such as `jq -r '.rate_limits.spend_limit.used_usd // empty'`. Before Claude Code v2.1.295, they stayed absent if you set `CLAUDE_CODE_DISABLE_NONESSENTIAL_TRAFFIC`, which turned that request off.

### Prompt cache fields

The `prompt_cache` object summarizes how the session's main conversation is using the [prompt cache](/docs/en/prompt-caching). Claude Code computes it from the cache token counts in the API's responses, so it works on every provider.

The object appears after the main conversation's first API response. Claude Code doesn't count subagent requests in these statistics. Requires Claude Code v2.1.251 or later.

The table lists each field with its meaning. Timestamps are Unix epoch seconds, the same unit as `rate_limits.*.resets_at`. A short status line usually shows one or two of these; `warm` and `hit_ratio` summarize the cache state most directly.

| Field | Description |
| - | - |
| `warm` | Whether the cached prefix is still within its TTL. `false` when the last response reported no cache tokens, even while `caching_observed` is `true` |
| `caching_observed` | Whether any response this session reported cache tokens. `false` means prompt caching is off, or your provider or gateway doesn't report it |
| `ttl` | [Cache lifetime](/docs/en/prompt-caching#cache-lifetime) of the current cached prefix: `"5m"` or `"1h"` |
| `expires_at` | When the cached prefix leaves its TTL and goes cold, in epoch seconds. `null` when the last response reported no cache tokens |
| `requests` | API requests recorded for the main conversation this session |
| `misses` | Requests that re-processed content the cache already held: more than 5% and at least 2,000 tokens of what the request could have read from cache, with no compaction or tool-result clearing to explain the shortfall in cache reads |
| `expected_rebuilds` | Cache rebuilds that followed a compaction or a clearing of old tool results |
| `hit_ratio` | Cache read tokens as a fraction of all input tokens this session, from 0 to 1. The denominator counts cache reads, cache writes, and uncached input. `null` while those counts are all zero |
| `cache_write_tokens` | All tokens written to the cache this session |
| `miss_recache_tokens` | Tokens written to the cache by the requests counted as misses |
| `last_miss_at` | When the last miss happened, in epoch seconds. `null` while the session has no misses |
| `last_miss_cause` | What Claude Code identified as the likely cause of the last miss, described under [Last miss cause](#last-miss-cause). Requires Claude Code v2.1.260 or later |
| `miss_causes` | How many of this session's diagnosed misses had each cause, keyed by the same cause names as `last_miss_cause`. Requires Claude Code v2.1.260 or later |
| `recache_tokens_if_cold` | Tokens the next request re-caches if the cache has gone cold by then. `null` right after a compaction or a clearing of old tool results, until the next request records the rewritten conversation's size |

Claude Code shows the same statistics in the terminal, on the [`/usage` command's `Prompt cache (main)` line](/docs/en/costs#prompt-cache-statistics).

#### Last miss cause

The `last_miss_cause` object reports what Claude Code identified as the likely cause of the most recent miss. Its `causes` array holds one or more cause names, such as `tools_changed`, `system_prompt_changed`, `ttl_expired_5m`, or `likely_server_side`. The object is `null` until the session's first miss, and again whenever Claude Code couldn't identify a cause for the most recent miss. Requires Claude Code v2.1.260 or later.

Two causes add counts to the object:

* `tools_added` and `tools_removed`: with `tools_changed`, how many tools were added to or removed from the request
* `system_char_delta`: with `system_prompt_changed`, the change in the system prompt's length, in characters

## Examples

These examples show common status line patterns. To use any example:

1. Save the script to a file like `~/.claude/statusline.sh` (or `.py`/`.js`)
2. Make it executable: `chmod +x ~/.claude/statusline.sh`
3. Add the path to your [settings](#manually-configure-a-status-line)

The Bash examples use [`jq`](https://jqlang.org/) to parse JSON.

### Context window usage

Display the current model and context usage with a visual progress bar.

Each script reads JSON from stdin, extracts the `used_percentage` field, and builds a 10-character bar where filled blocks (▓) represent usage:

![A status line showing model name and a progress bar with percentage](https://mintcdn.com/claude-code/DEDiQLmRznKLGtmF/images/statusline-context-window-usage.png?fit=max\&auto=format\&n=DEDiQLmRznKLGtmF\&q=85\&s=bb178ae4f89a1fcb328c91593c68ded4)

```bash Bash theme={null}
#!/bin/bash
# Read all of stdin into a variable
input=$(cat)

# Extract fields with jq, "// 0" provides fallback for null
MODEL=$(echo "$input" | jq -r '.model.display_name')
PCT=$(echo "$input" | jq -r '.context_window.used_percentage // 0' | cut -d. -f1)

# Build progress bar: printf -v creates a run of spaces, then
# ${var// /▓} replaces each space with a block character
BAR_WIDTH=10
FILLED=$((PCT * BAR_WIDTH / 100))
EMPTY=$((BAR_WIDTH - FILLED))
BAR=""
[ "$FILLED" -gt 0 ] && printf -v FILL "%${FILLED}s" && BAR="${FILL// /▓}"
[ "$EMPTY" -gt 0 ] && printf -v PAD "%${EMPTY}s" && BAR="${BAR}${PAD// /░}"

echo "[$MODEL] $BAR $PCT%"
```

```python Python theme={null}
#!/usr/bin/env python3
import json, sys

# json.load reads and parses stdin in one step
data = json.load(sys.stdin)
model = data['model']['display_name']
# "or 0" handles null values
pct = int(data.get('context_window', {}).get('used_percentage', 0) or 0)

# String multiplication builds the bar
filled = pct * 10 // 100
bar = '▓' * filled + '░' * (10 - filled)

print(f"[{model}] {bar} {pct}%")
```

```javascript Node.js theme={null}
#!/usr/bin/env node
// Node.js reads stdin asynchronously with events
let input = '';
process.stdin.on('data', chunk => input += chunk);
process.stdin.on('end', () => {
    const data = JSON.parse(input);
    const model = data.model.display_name;
    // Optional chaining (?.) safely handles null fields
    const pct = Math.floor(data.context_window?.used_percentage || 0);

    // String.repeat() builds the bar
    const filled = Math.floor(pct * 10 / 100);
    const bar = '▓'.repeat(filled) + '░'.repeat(10 - filled);

    console.log(`[${model}] ${bar} ${pct}%`);
});
```

### Git status with colors

Show git branch with color-coded indicators for staged and modified files. This script uses [ANSI escape codes](https://en.wikipedia.org/wiki/ANSI_escape_code#Colors) for terminal colors: `\033[32m` is green, `\033[33m` is yellow, and `\033[0m` resets to default.

![A status line showing model, directory, git branch, and colored indicators for staged and modified files](https://mintcdn.com/claude-code/DEDiQLmRznKLGtmF/images/statusline-git-context.png?fit=max\&auto=format\&n=DEDiQLmRznKLGtmF\&q=85\&s=13792de4192ad33a22ae8035462f636f)

Each script checks if the current directory is a git repository, counts staged and modified files, and displays color-coded indicators:

```bash Bash theme={null}
#!/bin/bash
input=$(cat)

MODEL=$(echo "$input" | jq -r '.model.display_name')
DIR=$(echo "$input" | jq -r '.workspace.current_dir')

GREEN='\033[32m'
YELLOW='\033[33m'
RESET='\033[0m'

if git rev-parse --git-dir > /dev/null 2>&1; then
    BRANCH=$(git branch --show-current 2>/dev/null)
    STAGED=$(git diff --cached --numstat 2>/dev/null | wc -l | tr -d ' ')
    MODIFIED=$(git diff --numstat 2>/dev/null | wc -l | tr -d ' ')

    GIT_STATUS=""
    [ "$STAGED" -gt 0 ] && GIT_STATUS="${GREEN}+${STAGED}${RESET}"
    [ "$MODIFIED" -gt 0 ] && GIT_STATUS="${GIT_STATUS}${YELLOW}~${MODIFIED}${RESET}"

    echo -e "[$MODEL] 📁 ${DIR##*/} | 🌿 $BRANCH $GIT_STATUS"
else
    echo "[$MODEL] 📁 ${DIR##*/}"
fi
```

```python Python theme={null}
#!/usr/bin/env python3
import json, sys, subprocess, os

data = json.load(sys.stdin)
model = data['model']['display_name']
directory = os.path.basename(data['workspace']['current_dir'])

GREEN, YELLOW, RESET = '\033[32m', '\033[33m', '\033[0m'

try:
    subprocess.check_output(['git', 'rev-parse', '--git-dir'], stderr=subprocess.DEVNULL)
    branch = subprocess.check_output(['git', 'branch', '--show-current'], text=True).strip()
    staged_output = subprocess.check_output(['git', 'diff', '--cached', '--numstat'], text=True).strip()
    modified_output = subprocess.check_output(['git', 'diff', '--numstat'], text=True).strip()
    staged = len(staged_output.split('\n')) if staged_output else 0
    modified = len(modified_output.split('\n')) if modified_output else 0

    git_status = f"{GREEN}+{staged}{RESET}" if staged else ""
    git_status += f"{YELLOW}~{modified}{RESET}" if modified else ""

    print(f"[{model}] 📁 {directory} | 🌿 {branch} {git_status}")
except:
    print(f"[{model}] 📁 {directory}")
```

```javascript Node.js theme={null}
#!/usr/bin/env node
const { execSync } = require('child_process');
const path = require('path');

let input = '';
process.stdin.on('data', chunk => input += chunk);
process.stdin.on('end', () => {
    const data = JSON.parse(input);
    const model = data.model.display_name;
    const dir = path.basename(data.workspace.current_dir);

    const GREEN = '\x1b[32m', YELLOW = '\x1b[33m', RESET = '\x1b[0m';

    try {
        execSync('git rev-parse --git-dir', { stdio: 'ignore' });
        const branch = execSync('git branch --show-current', { encoding: 'utf8' }).trim();
        const staged = execSync('git diff --cached --numstat', { encoding: 'utf8' }).trim().split('\n').filter(Boolean).length;
        const modified = execSync('git diff --numstat', { encoding: 'utf8' }).trim().split('\n').filter(Boolean).length;

        let gitStatus = staged ? `${GREEN}+${staged}${RESET}` : '';
        gitStatus += modified ? `${YELLOW}~${modified}${RESET}` : '';

        console.log(`[${model}] 📁 ${dir} | 🌿 ${branch} ${gitStatus}`);
    } catch {
        console.log(`[${model}] 📁 ${dir}`);
    }
});
```

### Cost and duration tracking

Track your session's estimated cost and elapsed time with the `cost.total_cost_usd` and `cost.total_duration_ms` [fields](#available-data).

Each script formats cost as currency and converts milliseconds to minutes and seconds:

![A status line showing model name, session cost, and duration](https://mintcdn.com/claude-code/DEDiQLmRznKLGtmF/images/statusline-cost-tracking.png?fit=max\&auto=format\&n=DEDiQLmRznKLGtmF\&q=85\&s=7352e6b2a0593d8329efd784145667bf)

```bash Bash theme={null}
#!/bin/bash
input=$(cat)

MODEL=$(echo "$input" | jq -r '.model.display_name')
COST=$(echo "$input" | jq -r '.cost.total_cost_usd // 0')
DURATION_MS=$(echo "$input" | jq -r '.cost.total_duration_ms // 0')

COST_FMT=$(printf '$%.2f' "$COST")
DURATION_SEC=$((DURATION_MS / 1000))
MINS=$((DURATION_SEC / 60))
SECS=$((DURATION_SEC % 60))

echo "[$MODEL] 💰 $COST_FMT | ⏱️ ${MINS}m ${SECS}s"
```

```python Python theme={null}
#!/usr/bin/env python3
import json, sys

data = json.load(sys.stdin)
model = data['model']['display_name']
cost = data.get('cost', {}).get('total_cost_usd', 0) or 0
duration_ms = data.get('cost', {}).get('total_duration_ms', 0) or 0

duration_sec = duration_ms // 1000
mins, secs = duration_sec // 60, duration_sec % 60

print(f"[{model}] 💰 ${cost:.2f} | ⏱️ {mins}m {secs}s")
```

```javascript Node.js theme={null}
#!/usr/bin/env node
let input = '';
process.stdin.on('data', chunk => input += chunk);
process.stdin.on('end', () => {
    const data = JSON.parse(input);
    const model = data.model.display_name;
    const cost = data.cost?.total_cost_usd || 0;
    const durationMs = data.cost?.total_duration_ms || 0;

    const durationSec = Math.floor(durationMs / 1000);
    const mins = Math.floor(durationSec / 60);
    const secs = durationSec % 60;

    console.log(`[${model}] 💰 $${cost.toFixed(2)} | ⏱️ ${mins}m ${secs}s`);
});
```

### Display multiple lines

Your script can output multiple lines to create a richer display.

![A multi-line status line showing model name, directory, git branch on the first line, and a context usage progress bar with cost and duration on the second line](https://mintcdn.com/claude-code/DEDiQLmRznKLGtmF/images/statusline-multiline.png?fit=max\&auto=format\&n=DEDiQLmRznKLGtmF\&q=85\&s=2238cb200c8dfb9b9f8c83ef0f82fcf9)

This example combines several techniques: threshold-based colors (green under 70%, yellow 70-89%, red 90%+), a progress bar, and git branch info. Each `print` or `echo` statement creates a separate row:

```bash Bash theme={null}
#!/bin/bash
input=$(cat)

MODEL=$(echo "$input" | jq -r '.model.display_name')
DIR=$(echo "$input" | jq -r '.workspace.current_dir')
COST=$(echo "$input" | jq -r '.cost.total_cost_usd // 0')
PCT=$(echo "$input" | jq -r '.context_window.used_percentage // 0' | cut -d. -f1)
DURATION_MS=$(echo "$input" | jq -r '.cost.total_duration_ms // 0')

CYAN='\033[36m'; GREEN='\033[32m'; YELLOW='\033[33m'; RED='\033[31m'; RESET='\033[0m'

# Pick bar color based on context usage
if [ "$PCT" -ge 90 ]; then BAR_COLOR="$RED"
elif [ "$PCT" -ge 70 ]; then BAR_COLOR="$YELLOW"
else BAR_COLOR="$GREEN"; fi

FILLED=$((PCT / 10)); EMPTY=$((10 - FILLED))
printf -v FILL "%${FILLED}s"; printf -v PAD "%${EMPTY}s"
BAR="${FILL// /█}${PAD// /░}"

MINS=$((DURATION_MS / 60000)); SECS=$(((DURATION_MS % 60000) / 1000))

BRANCH=""
git rev-parse --git-dir > /dev/null 2>&1 && BRANCH=" | 🌿 $(git branch --show-current 2>/dev/null)"

echo -e "${CYAN}[$MODEL]${RESET} 📁 ${DIR##*/}$BRANCH"
COST_FMT=$(printf '$%.2f' "$COST")
echo -e "${BAR_COLOR}${BAR}${RESET} ${PCT}% | ${YELLOW}${COST_FMT}${RESET} | ⏱️ ${MINS}m ${SECS}s"
```

```python Python theme={null}
#!/usr/bin/env python3
import json, sys, subprocess, os

data = json.load(sys.stdin)
model = data['model']['display_name']
directory = os.path.basename(data['workspace']['current_dir'])
cost = data.get('cost', {}).get('total_cost_usd', 0) or 0
pct = int(data.get('context_window', {}).get('used_percentage', 0) or 0)
duration_ms = data.get('cost', {}).get('total_duration_ms', 0) or 0

CYAN, GREEN, YELLOW, RED, RESET = '\033[36m', '\033[32m', '\033[33m', '\033[31m', '\033[0m'

bar_color = RED if pct >= 90 else YELLOW if pct >= 70 else GREEN
filled = pct // 10
bar = '█' * filled + '░' * (10 - filled)

mins, secs = duration_ms // 60000, (duration_ms % 60000) // 1000

try:
    branch = subprocess.check_output(['git', 'branch', '--show-current'], text=True, stderr=subprocess.DEVNULL).strip()
    branch = f" | 🌿 {branch}" if branch else ""
except:
    branch = ""

print(f"{CYAN}[{model}]{RESET} 📁 {directory}{branch}")
print(f"{bar_color}{bar}{RESET} {pct}% | {YELLOW}${cost:.2f}{RESET} | ⏱️ {mins}m {secs}s")
```

```javascript Node.js theme={null}
#!/usr/bin/env node
const { execSync } = require('child_process');
const path = require('path');

let input = '';
process.stdin.on('data', chunk => input += chunk);
process.stdin.on('end', () => {
    const data = JSON.parse(input);
    const model = data.model.display_name;
    const dir = path.basename(data.workspace.current_dir);
    const cost = data.cost?.total_cost_usd || 0;
    const pct = Math.floor(data.context_window?.used_percentage || 0);
    const durationMs = data.cost?.total_duration_ms || 0;

    const CYAN = '\x1b[36m', GREEN = '\x1b[32m', YELLOW = '\x1b[33m', RED = '\x1b[31m', RESET = '\x1b[0m';

    const barColor = pct >= 90 ? RED : pct >= 70 ? YELLOW : GREEN;
    const filled = Math.floor(pct / 10);
    const bar = '█'.repeat(filled) + '░'.repeat(10 - filled);

    const mins = Math.floor(durationMs / 60000);
    const secs = Math.floor((durationMs % 60000) / 1000);

    let branch = '';
    try {
        branch = execSync('git branch --show-current', { encoding: 'utf8', stdio: ['pipe', 'pipe', 'ignore'] }).trim();
        branch = branch ? ` | 🌿 ${branch}` : '';
    } catch {}

    console.log(`${CYAN}[${model}]${RESET} 📁 ${dir}${branch}`);
    console.log(`${barColor}${bar}${RESET} ${pct}% | ${YELLOW}$${cost.toFixed(2)}${RESET} | ⏱️ ${mins}m ${secs}s`);
});
```

### Clickable links

This example creates a clickable link to your GitHub repository. Hold Cmd (macOS) or Ctrl (Windows/Linux) and click to open the link in your browser.

![A status line showing a clickable link to a GitHub repository](https://mintcdn.com/claude-code/DEDiQLmRznKLGtmF/images/statusline-links.png?fit=max\&auto=format\&n=DEDiQLmRznKLGtmF\&q=85\&s=5e0c842e143c7edcc32fc92c39f5d4fb)

Each script gets the git remote URL, converts SSH format to HTTPS, and wraps the repo name in OSC 8 escape codes. The Bash version uses `printf '%b'` which interprets backslash escapes more reliably than `echo -e` across different shells:

```bash Bash theme={null}
#!/bin/bash
input=$(cat)

MODEL=$(echo "$input" | jq -r '.model.display_name')

# Convert git SSH URL to HTTPS
REMOTE=$(git remote get-url origin 2>/dev/null | sed 's/git@github.com:/https:\/\/github.com\//' | sed 's/\.git$//')

if [ -n "$REMOTE" ]; then
    REPO_NAME=$(basename "$REMOTE")
    # OSC 8 format: \e]8;;URL\a then TEXT then \e]8;;\a
    # printf %b interprets escape sequences reliably across shells
    printf '%b' "[$MODEL] 🔗 \e]8;;${REMOTE}\a${REPO_NAME}\e]8;;\a\n"
else
    echo "[$MODEL]"
fi
```

```python Python theme={null}
#!/usr/bin/env python3
import json, sys, subprocess, re, os

data = json.load(sys.stdin)
model = data['model']['display_name']

# Get git remote URL
try:
    remote = subprocess.check_output(
        ['git', 'remote', 'get-url', 'origin'],
        stderr=subprocess.DEVNULL, text=True
    ).strip()
    # Convert SSH to HTTPS format
    remote = re.sub(r'^git@github\.com:', 'https://github.com/', remote)
    remote = re.sub(r'\.git$', '', remote)
    repo_name = os.path.basename(remote)
    # OSC 8 escape sequences
    link = f"\033]8;;{remote}\a{repo_name}\033]8;;\a"
    print(f"[{model}] 🔗 {link}")
except:
    print(f"[{model}]")
```

```javascript Node.js theme={null}
#!/usr/bin/env node
const { execSync } = require('child_process');
const path = require('path');

let input = '';
process.stdin.on('data', chunk => input += chunk);
process.stdin.on('end', () => {
    const data = JSON.parse(input);
    const model = data.model.display_name;

    try {
        let remote = execSync('git remote get-url origin', { encoding: 'utf8', stdio: ['pipe', 'pipe', 'ignore'] }).trim();
        // Convert SSH to HTTPS format
        remote = remote.replace(/^git@github\.com:/, 'https://github.com/').replace(/\.git$/, '');
        const repoName = path.basename(remote);
        // OSC 8 escape sequences
        const link = `\x1b]8;;${remote}\x07${repoName}\x1b]8;;\x07`;
        console.log(`[${model}] 🔗 ${link}`);
    } catch {
        console.log(`[${model}]`);
    }
});
```

### Rate limit usage

Display claude.ai subscription rate limit usage, or your spend against a Claude apps gateway spend limit, in the status line. For subscribers, the `rate_limits` object can contain a rolling `five_hour` window and a weekly `seven_day` window. Each window provides `used_percentage`, from 0 to 100, and `resets_at`, the Unix epoch seconds when the window resets. Behind a gateway, read the `spend_limit` object, described under [spend limit fields](#spend-limit-fields).

The `rate_limits` object is only present for claude.ai Pro, Max, and Ultra subscribers, or behind a Claude apps gateway with spend limits, and only after the first API response. Each script handles the absent fields gracefully, and behind a gateway prints `spend: $314.12 / $500`, or `spend: 63%` while the dollar fields are absent:

```bash Bash theme={null}
#!/bin/bash
input=$(cat)

MODEL=$(echo "$input" | jq -r '.model.display_name')
# "// empty" produces no output when rate_limits is absent
FIVE_H=$(echo "$input" | jq -r '.rate_limits.five_hour.used_percentage // empty')
WEEK=$(echo "$input" | jq -r '.rate_limits.seven_day.used_percentage // empty')

LIMITS=""
[ -n "$FIVE_H" ] && LIMITS="5h: $(printf '%.0f' "$FIVE_H")%"
[ -n "$WEEK" ] && LIMITS="${LIMITS:+$LIMITS }7d: $(printf '%.0f' "$WEEK")%"

# Behind a Claude apps gateway: dollars when the gateway reports them, else the percentage
SPEND_PCT=$(echo "$input" | jq -r '.rate_limits.spend_limit.used_percentage // empty')
SPEND_USD=$(echo "$input" | jq -r '.rate_limits.spend_limit | select(.used_usd != null) | "$\(.used_usd) / $\(.limit_usd)"')
[ -n "$SPEND_PCT" ] && LIMITS="${LIMITS:+$LIMITS }spend: ${SPEND_USD:-$(printf '%.0f' "$SPEND_PCT")%}"

[ -n "$LIMITS" ] && echo "[$MODEL] | $LIMITS" || echo "[$MODEL]"
```

```python Python theme={null}
#!/usr/bin/env python3
import json, sys

data = json.load(sys.stdin)
model = data['model']['display_name']

parts = []
rate = data.get('rate_limits', {})
five_h = rate.get('five_hour', {}).get('used_percentage')
week = rate.get('seven_day', {}).get('used_percentage')

if five_h is not None:
    parts.append(f"5h: {five_h:.0f}%")
if week is not None:
    parts.append(f"7d: {week:.0f}%")

# Behind a Claude apps gateway: dollars when the gateway reports them, else the percentage
spend = rate.get('spend_limit', {})
if spend.get('used_percentage') is not None:
    if spend.get('used_usd') is not None:
        parts.append(f"spend: ${spend['used_usd']} / ${spend['limit_usd']}")
    else:
        parts.append(f"spend: {spend['used_percentage']:.0f}%")

if parts:
    print(f"[{model}] | {' '.join(parts)}")
else:
    print(f"[{model}]")
```

```javascript Node.js theme={null}
#!/usr/bin/env node
let input = '';
process.stdin.on('data', chunk => input += chunk);
process.stdin.on('end', () => {
    const data = JSON.parse(input);
    const model = data.model.display_name;

    const parts = [];
    const fiveH = data.rate_limits?.five_hour?.used_percentage;
    const week = data.rate_limits?.seven_day?.used_percentage;

    if (fiveH != null) parts.push(`5h: ${Math.round(fiveH)}%`);
    if (week != null) parts.push(`7d: ${Math.round(week)}%`);

    // Behind a Claude apps gateway: dollars when the gateway reports them, else the percentage
    const spend = data.rate_limits?.spend_limit;
    if (spend?.used_percentage != null) {
        parts.push(spend.used_usd != null
            ? `spend: $${spend.used_usd} / $${spend.limit_usd}`
            : `spend: ${Math.round(spend.used_percentage)}%`);
    }

    console.log(parts.length ? `[${model}] | ${parts.join(' ')}` : `[${model}]`);
});
```

### Cache expensive operations

Your status line script runs frequently during active sessions. Commands like `git status` or `git diff` can be slow, especially in large repositories. This example caches git information to a temp file and only refreshes it every 5 seconds.

The cache filename needs to be stable across status line invocations within a session, but unique across sessions so concurrent sessions in different repositories don't read each other's cached git state. Process-based identifiers like `$$`, `os.getpid()`, or `process.pid` change on every invocation and defeat the cache. Use the `session_id` from the JSON input instead: it's stable for the lifetime of a session and unique per session.

Each script checks if the cache file is missing or older than 5 seconds before running git commands:

```bash Bash theme={null}
#!/bin/bash
input=$(cat)

MODEL=$(echo "$input" | jq -r '.model.display_name')
DIR=$(echo "$input" | jq -r '.workspace.current_dir')
SESSION_ID=$(echo "$input" | jq -r '.session_id')

CACHE_FILE="/tmp/statusline-git-cache-$SESSION_ID"
CACHE_MAX_AGE=5  # seconds

cache_is_stale() {
    [ ! -f "$CACHE_FILE" ] || \
    # stat -c %Y (Linux) or stat -f %m (macOS) prints the file's last-modified
    # time. The Linux form must run first: on Linux, the macOS form prints a
    # filesystem report to stdout before failing, and that output would be
    # captured by the command substitution and break the arithmetic.
    [ $(($(date +%s) - $(stat -c %Y "$CACHE_FILE" 2>/dev/null || stat -f %m "$CACHE_FILE" 2>/dev/null || echo 0))) -gt $CACHE_MAX_AGE ]
}

if cache_is_stale; then
    if git rev-parse --git-dir > /dev/null 2>&1; then
        BRANCH=$(git branch --show-current 2>/dev/null)
        STAGED=$(git diff --cached --numstat 2>/dev/null | wc -l | tr -d ' ')
        MODIFIED=$(git diff --numstat 2>/dev/null | wc -l | tr -d ' ')
        echo "$BRANCH|$STAGED|$MODIFIED" > "$CACHE_FILE"
    else
        echo "||" > "$CACHE_FILE"
    fi
fi

IFS='|' read -r BRANCH STAGED MODIFIED < "$CACHE_FILE"

if [ -n "$BRANCH" ]; then
    echo "[$MODEL] 📁 ${DIR##*/} | 🌿 $BRANCH +$STAGED ~$MODIFIED"
else
    echo "[$MODEL] 📁 ${DIR##*/}"
fi
```

```python Python theme={null}
#!/usr/bin/env python3
import json, sys, subprocess, os, tempfile, time

data = json.load(sys.stdin)
model = data['model']['display_name']
directory = os.path.basename(data['workspace']['current_dir'])
session_id = data['session_id']

CACHE_FILE = os.path.join(tempfile.gettempdir(), f"statusline-git-cache-{session_id}")
CACHE_MAX_AGE = 5  # seconds

def cache_is_stale():
    if not os.path.exists(CACHE_FILE):
        return True
    return time.time() - os.path.getmtime(CACHE_FILE) > CACHE_MAX_AGE

if cache_is_stale():
    try:
        subprocess.check_output(['git', 'rev-parse', '--git-dir'], stderr=subprocess.DEVNULL)
        branch = subprocess.check_output(['git', 'branch', '--show-current'], text=True).strip()
        staged = subprocess.check_output(['git', 'diff', '--cached', '--numstat'], text=True).strip()
        modified = subprocess.check_output(['git', 'diff', '--numstat'], text=True).strip()
        staged_count = len(staged.split('\n')) if staged else 0
        modified_count = len(modified.split('\n')) if modified else 0
        with open(CACHE_FILE, 'w') as f:
            f.write(f"{branch}|{staged_count}|{modified_count}")
    except:
        with open(CACHE_FILE, 'w') as f:
            f.write("||")

with open(CACHE_FILE) as f:
    branch, staged, modified = f.read().strip().split('|')

if branch:
    print(f"[{model}] 📁 {directory} | 🌿 {branch} +{staged} ~{modified}")
else:
    print(f"[{model}] 📁 {directory}")
```

```javascript Node.js theme={null}
#!/usr/bin/env node
const { execSync } = require('child_process');
const fs = require('fs');
const os = require('os');
const path = require('path');

let input = '';
process.stdin.on('data', chunk => input += chunk);
process.stdin.on('end', () => {
    const data = JSON.parse(input);
    const model = data.model.display_name;
    const dir = path.basename(data.workspace.current_dir);
    const sessionId = data.session_id;

    const CACHE_FILE = path.join(os.tmpdir(), `statusline-git-cache-${sessionId}`);
    const CACHE_MAX_AGE = 5; // seconds

    const cacheIsStale = () => {
        if (!fs.existsSync(CACHE_FILE)) return true;
        return (Date.now() / 1000) - fs.statSync(CACHE_FILE).mtimeMs / 1000 > CACHE_MAX_AGE;
    };

    if (cacheIsStale()) {
        try {
            execSync('git rev-parse --git-dir', { stdio: 'ignore' });
            const branch = execSync('git branch --show-current', { encoding: 'utf8' }).trim();
            const staged = execSync('git diff --cached --numstat', { encoding: 'utf8' }).trim().split('\n').filter(Boolean).length;
            const modified = execSync('git diff --numstat', { encoding: 'utf8' }).trim().split('\n').filter(Boolean).length;
            fs.writeFileSync(CACHE_FILE, `${branch}|${staged}|${modified}`);
        } catch {
            fs.writeFileSync(CACHE_FILE, '||');
        }
    }

    const [branch, staged, modified] = fs.readFileSync(CACHE_FILE, 'utf8').trim().split('|');

    if (branch) {
        console.log(`[${model}] 📁 ${dir} | 🌿 ${branch} +${staged} ~${modified}`);
    } else {
        console.log(`[${model}] 📁 ${dir}`);
    }
});
```

### Windows configuration

On Windows, Claude Code runs status line commands through Git Bash when Git Bash is installed, or through PowerShell when Git Bash is absent.

Git Bash treats unquoted backslashes as escape characters, so a Windows-style path such as `C:\Users\username\script.mjs` reaches the script runner with its separators removed and the command fails without a visible error. Write file paths in the `command` string with forward slashes, as shown in the examples below. The `~` shorthand also works and expands to your Windows home directory.

To run a PowerShell script as your status line, invoke it via `powershell`. This works whether Claude Code routes the command through Git Bash or PowerShell:

```json settings.json theme={null}
{
  "statusLine": {
    "type": "command",
    "command": "powershell -NoProfile -File C:/Users/username/.claude/statusline.ps1"
  }
}
```

```powershell statusline.ps1 theme={null}
$input_json = $input | Out-String | ConvertFrom-Json
$cwd = $input_json.cwd
$model = $input_json.model.display_name
$used = $input_json.context_window.used_percentage
$dirname = Split-Path $cwd -Leaf

if ($used) {
    Write-Host "$dirname [$model] ctx: $used%"
} else {
    Write-Host "$dirname [$model]"
}
```

Or, when Git Bash is installed, run a Bash script directly:

```json settings.json theme={null}
{
  "statusLine": {
    "type": "command",
    "command": "~/.claude/statusline.sh"
  }
}
```

```bash statusline.sh theme={null}
#!/usr/bin/env bash
input=$(cat)
cwd=$(echo "$input" | grep -o '"cwd":"[^"]*"' | cut -d'"' -f4)
model=$(echo "$input" | grep -o '"display_name":"[^"]*"' | cut -d'"' -f4)
dirname="${cwd##*[/\\]}"
echo "$dirname [$model]"
```

## Tips

* **Test with mock input**: `echo '{"model":{"display_name":"Opus"},"workspace":{"current_dir":"/home/user/project"},"context_window":{"used_percentage":25},"session_id":"test-session-abc"}' | ./statusline.sh`
* **Keep output short**: the status bar has limited width, so long output may get truncated or wrap awkwardly
* **Cache slow operations**: your script runs frequently during active sessions, so commands like `git status` can cause lag. See the [caching example](#cache-expensive-operations) for how to handle this.

Community projects like [ccstatusline](https://github.com/sirmalloc/ccstatusline) and [starship-claude](https://github.com/martinemde/starship-claude) provide pre-built configurations with themes and additional features.

## Troubleshooting

If the status line is blank, start with [Status line not appearing](#status-line-not-appearing). A folder you haven't trusted and a script that fails also leave it blank, as [Workspace trust required](#workspace-trust-required) and [Script errors or hangs](#script-errors-or-hangs) describe.

### Status line not appearing

If you configured a status line and nothing shows at the bottom of the interface, work through these checks:

* Verify your script is executable: `chmod +x ~/.claude/statusline.sh`
* Check that your script outputs to stdout, not stderr
* Run your script manually to verify it produces output
* On Windows with Git Bash installed, backslashes in the `command` path are likely being consumed as escape characters before the script runs. Use forward slashes in the path. See [Windows configuration](#windows-configuration).
* If `disableAllHooks` is `true` outside managed settings after [settings precedence](/docs/en/hooks#disable-or-remove-hooks) applies, Claude Code runs only a `statusLine` from managed settings, and with no managed `statusLine` the status line is disabled. Remove the setting, or set it to `false` in the file that sets it, to re-enable. See [`disableAllHooks`](/docs/en/settings-reference#disableallhooks).
* If your organization sets `allowManagedHooksOnly` in managed settings, your custom status line disappears without warning: you can only get a status line from a `statusLine` value in those managed settings. See [what runs under `allowManagedHooksOnly`](/docs/en/settings-reference#what-runs-under-allowmanagedhooksonly) for the full behavior, and ask your administrator whether this setting applies to you.
* Run `claude --debug` to log your script's stderr on every status line invocation, and its exit code on the first invocation in a session
* Ask Claude to read your settings file and execute the `statusLine` command directly to surface errors

### Status line shows `--` or empty values

Fields may be `null` before the first API response completes, so handle null values in your script with fallbacks such as `// 0` in jq. Restart Claude Code if values remain empty after multiple messages.

### Context percentage shows unexpected values

The status line reports the counts from the last API response, while `/context` adds an estimate for messages added since that response, so `/context` can read higher until the next response. Use `used_percentage` for the simplest accurate context state. For the formula behind `used_percentage`, see [Context window fields](#context-window-fields).

### OSC 8 links not clickable

Whether a link is clickable depends on your terminal, on whether Claude Code detects hyperlink support in it, on whether SSH or tmux strips the escape sequence, and on how your script prints it:

* Verify your terminal supports OSC 8 hyperlinks (iTerm2, Kitty, WezTerm)

* Terminal.app does not support clickable links

* If link text appears but isn't clickable, Claude Code may not have detected hyperlink support in your terminal. Set the `FORCE_HYPERLINK` environment variable to override detection before launching Claude Code:

  ```bash theme={null}
  FORCE_HYPERLINK=1 claude
  ```

  In PowerShell, set the variable in the current session first:

  ```powershell theme={null}
  $env:FORCE_HYPERLINK = "1"; claude
  ```

* SSH and tmux sessions may strip OSC sequences depending on configuration

* If escape sequences appear as literal text like `\e]8;;`, use `printf '%b'` instead of `echo -e` for more reliable escape handling

### Display glitches with escape sequences

Complex escape sequences (ANSI colors, OSC 8 links) can occasionally cause garbled output if they overlap with other UI updates. Multi-line status lines with escape codes are more prone to rendering issues than single-line plain text.

If you see corrupted text, try simplifying your script to plain text output.

### Workspace trust required

Until you accept the workspace trust dialog, the status line stays blank. Because `statusLine` executes a shell command, Claude Code runs it under the same [workspace trust rule as hooks in settings files](/docs/en/permissions#what-runs-before-you-trust-a-folder). Accepting the dialog for the folder, or for a parent directory whose trust extends to it, is enough.

Until then, `claude --debug` logs `Status line command skipped: workspace trust not accepted`. Restart Claude Code and accept the trust dialog to enable it.

### Script errors or hangs

Claude Code displays your script's output only after the script exits with code 0:

* Scripts that exit with non-zero codes or produce no output cause the status line to go blank
* Slow scripts block the status line from updating until they complete. Keep scripts fast to avoid stale output.
* If a new update triggers while a slow script is running, the in-flight script is cancelled
* Test your script independently with mock input before configuring it

### Notifications share the status line row

Outside [fullscreen rendering](/docs/en/fullscreen), Claude Code shows notifications on the same row as your status line. In fullscreen rendering, Claude Code gives notifications a row of their own.

* If you can run the [`/notifications`](/docs/en/commands#all-commands) command, new notifications appear below your status line
* System notifications like auto-updates display on the right side of the row. Transient notifications such as the context-low warning also cycle through this area.
* Enabling verbose mode adds a token counter to this area, showing the size of your context as the last API response reported it, not the [per-turn count beside the spinner](/docs/en/costs#read-the-token-count-beside-the-spinner)
* When a notification doesn't fit beside your status line, the notification moves to a row below