# Configure your terminal for Claude Code
Source: https://code.claude.com/docs/en/terminal-config

Fix Shift+Enter for newlines, get a terminal bell when Claude finishes, configure tmux, match the color theme, and enable Vim mode in the Claude Code CLI.

Claude Code works in any terminal without configuration. This page is for when something specific isn't behaving the way you expect. Find your symptom below.

* [Shift+Enter submits instead of inserting a newline](#enter-multiline-prompts)
* [Option-key shortcuts do nothing on macOS](#enable-option-key-shortcuts-on-macos)
* [No sound or alert when Claude finishes](#get-a-terminal-bell-or-notification)
* [You run Claude Code inside tmux](#configure-tmux)
* [Backspace deletes a whole word on Windows](#fix-backspace-deleting-a-whole-word-on-windows)
* [Display flickers or scrollback jumps](#switch-to-fullscreen-rendering)
* [You want Vim keys in the prompt](#edit-prompts-with-vim-keybindings)

This page is about getting your terminal to send the right signals to Claude Code. To change which keys Claude Code itself responds to, see [keybindings](/docs/en/keybindings) instead.

## Enter multiline prompts

Pressing Enter submits your message. To add a line break without submitting, press Ctrl+J, or type `\` and then press Enter. Both work in every terminal with no setup.

In most terminals you can also press Shift+Enter, but support varies by terminal emulator:

| Terminal | Shift+Enter for newline |
| :- | :- |
| Ghostty, Kitty, iTerm2, WezTerm, Warp, Windows Terminal 1.25 or later | Works without setup |
| Other terminals that support the kitty keyboard protocol, such as foot and Alacritty 0.16 or later | Works without setup. Requires Claude Code v2.1.269 or later |
| VS Code, Cursor, Devin Desktop, Alacritty before 0.16, Zed | Run `/terminal-setup` once |
| gnome-terminal, Windows Terminal before 1.25, JetBrains IDEs such as PyCharm and Android Studio | Not available; use Ctrl+J or `\` then Enter |

For VS Code, Cursor, Devin Desktop, Alacritty before 0.16, and Zed, `/terminal-setup` writes a Shift+Enter keybinding into the terminal's configuration file. On the first run you see a confirmation such as `Installed VSCode terminal Shift+Enter key binding`. Existing bindings are left in place; if you see a message such as `VSCode terminal Shift+Enter key binding already configured`, no change was made. Run `/terminal-setup` directly in the host terminal rather than inside tmux or screen, since it needs to write to the host terminal's configuration.

In VS Code, Cursor, and Devin Desktop, `/terminal-setup` also updates two editor settings: it sets `terminal.integrated.gpuAcceleration` to `"off"` to prevent garbled text in the integrated terminal, and it sets `terminal.integrated.mouseWheelScrollSensitivity` for smoother scrolling in [fullscreen mode](/docs/en/fullscreen). To undo the GPU acceleration change, set it back to `"auto"` and reload the editor window.

In Zed, `/terminal-setup` updates your `keymap.json` in place:

* If the keymap already has bindings and none of them is a Terminal `shift-enter`, Claude Code first backs it up to a copy in the same directory, such as `keymap.json.1a2b3c4d.bak`, then merges the Shift+Enter binding into your keymap, keeping your other keybindings and comments
* If Claude Code can't read or parse the keymap, can't back it up, or can't verify the merged result, it [leaves the file unchanged and prints the keybinding block to add yourself](/docs/en/errors#terminal-setup-left-your-zed-keymap-unchanged)
* If the keymap is a symlink, [add the keybinding yourself](/docs/en/errors#terminal-setup-left-your-zed-keymap-unchanged)

If you are running inside tmux, Shift+Enter also requires the [tmux configuration below](#configure-tmux).

To bind newline to a different key, or to swap behavior so Enter inserts a newline and Shift+Enter submits, map the `chat:newline` and `chat:submit` actions in your [keybindings file](/docs/en/keybindings).

## Enable Option key shortcuts on macOS

Some Claude Code shortcuts use the Option key, such as Option+Enter for a newline or Option+P to switch models. On macOS, most terminals do not send Option as a modifier by default, so these shortcuts do nothing until you enable it. The terminal setting for this is usually labeled "Use Option as Meta Key"; Meta is the historical Unix name for the key now labeled Option or Alt.

> [tab] Apple Terminal
>
> Open Settings → Profiles → Keyboard and check "Use Option as Meta Key".
>
> `/terminal-setup` and the first-run terminal setup prompt enable this setting only on macOS 26 and earlier. Both also turn off your profile's audible bell.
>
> In [screen reader mode](/docs/en/accessibility), `/terminal-setup` leaves the bell setting unchanged so the terminal bell stays audible. If an earlier run turned the bell off, turn it back on under Settings → Profiles → Advanced → "Audible bell".

> [tab] iTerm2
>
> Open Settings → Profiles → Keys → General and set Left Option key and Right Option key to "Esc+".
>
> Running `/terminal-setup` in iTerm2 enables "Applications in terminal may access clipboard" under Settings → General → Selection so the `/copy` command can write to your system clipboard. The command detects iTerm2 even when run from inside tmux. Restart iTerm2 for the change to take effect.

> [tab] VS Code
>
> Add `"terminal.integrated.macOptionIsMeta": true` to your VS Code settings.

For Ghostty, Kitty, and other terminals, look for an Option-as-Alt or Option-as-Meta setting in the terminal's configuration file.

## Get a terminal bell or notification

When Claude finishes a task or pauses for a permission prompt, and you appear to be away from the terminal, it fires a notification event. See [when each notification type fires](/docs/en/hooks#notification) for the exact timing. Surfacing this as a terminal bell or desktop notification lets you switch to other work while a long task runs.

By default, Claude Code sends a desktop notification in some terminals, and a bell character or nothing in others:

* **Ghostty, Kitty, and iTerm2, when Claude Code detects them**: a desktop notification, which iTerm2 shows only after you turn on its alert settings.
* **Apple Terminal**: no sound. When Claude Code finds "Audible bell" off in your Terminal profile, it sends a bell character, and otherwise nothing. That bell character shows as a window flash, or a Dock bounce while Terminal is in the background, if that profile's "Visual bell" or Dock bounce option is on.
* **Other terminals**: nothing.

To make Claude Code send the bell character whatever the terminal or profile, set [`preferredNotifChannel`](/docs/en/settings-reference#preferrednotifchannel) to `"terminal_bell"`. In Apple Terminal, also turn on **Audible bell** under **Settings > Profiles > Advanced** to hear it. The following settings entry sets the channel:

```json ~/.claude/settings.json theme={null}
{
  "preferredNotifChannel": "terminal_bell"
}
```

To receive the desktop notification in Ghostty, Kitty, or iTerm2 over SSH outside tmux, keep `preferredNotifChannel` at its default, `"auto"`. Before v2.1.326, set it to `"iterm2"`, `"kitty"`, or `"ghostty"` on the machine running Claude Code. iTerm2 requires you to enable forwarding:

1. In iTerm2, go to **Settings > Profiles > Terminal**.
2. Check the **Notification Center Alerts** box.
3. Click the **Filter Alerts** button and enable the **Send escape sequence-generated alerts** option.

If notifications still do not appear, confirm that your terminal application has notification permission in your OS settings, and if you are running inside tmux, [enable passthrough](#configure-tmux).

### Play a sound with a Notification hook

In any terminal you can configure a [Notification hook](/docs/en/hooks-guide#get-notified-when-claude-needs-input) to play a sound or run a custom command when Claude needs your attention. Hooks run alongside the built-in notification rather than replacing it, so terminals that do not receive a desktop notification, such as Warp or the VS Code integrated terminal, can use a hook or set `preferredNotifChannel` to `"terminal_bell"` instead.

The example below plays a system sound on macOS. The linked guide has desktop notification commands for macOS, Linux, and Windows.

```json ~/.claude/settings.json theme={null}
{
  "hooks": {
    "Notification": [
      {
        "hooks": [{ "type": "command", "command": "afplay /System/Library/Sounds/Glass.aiff" }]
      }
    ]
  }
}
```

## See session status in your terminal

If your terminal implements the OSC 7501 Program Status Protocol, it can show whether each interactive Claude Code session is working, waiting on you, or done, which helps when you run long tasks or several sessions at once. There is nothing to turn on in Claude Code. To find out whether your terminal implements the protocol and where it shows the status, check its documentation.

If it does and you see no status for a session, check for each of these causes:

* **Claude Code version**: status reporting requires Claude Code v2.1.295 or later. Run `claude --version` in your shell to check.
* **tmux**: inside tmux, Claude Code checks tmux for support instead of your terminal, and [`allow-passthrough`](#configure-tmux) has no effect on that. Start the session outside tmux.
* **Background session**: [attach to the session](/docs/en/agent-view#attach-to-a-session) to see its status in your terminal, or check its row in [agent view](/docs/en/agent-view). Status reporting while you're attached requires Claude Code v2.1.326 or later. If the session still runs an earlier version after you update, run [`claude respawn <id>`](/docs/en/agent-view#manage-sessions-from-the-shell) in your shell to restart it.
* **[`CLAUDE_CODE_DISABLE_TERMINAL_TITLE`](/docs/en/env-vars#variables)**: if you set this variable to `1`, Claude Code doesn't check for support or report status. Unset it.

The tab title doesn't start with a status glyph in a terminal that reports support for the protocol. The terminal shows the session's state itself, so Claude Code leaves out the glyph it puts in front of the title in other terminals.

## Configure tmux

When Claude Code runs inside tmux, by default Shift+Enter submits instead of inserting a newline, and desktop notifications don't reach the outer terminal. Add these lines to `~/.tmux.conf`, then run `tmux source-file ~/.tmux.conf` to apply them to the running server:

```bash ~/.tmux.conf theme={null}
set -g allow-passthrough on
set -g focus-events on
set -s extended-keys on
set -as terminal-features 'xterm*:extkeys'
```

To use Shift+Enter, keep the last two lines, then detach from tmux, attach again, and restart Claude Code. To send notifications from a visible pane to Ghostty, Kitty, or iTerm2, keep the `allow-passthrough` line and restart Claude Code. With this sample, a pane in a window you aren't viewing sends none. Before v2.1.326 or inside tmux older than 3.3, which has no `allow-passthrough`, set [`preferredNotifChannel`](/docs/en/settings-reference#preferrednotifchannel) to `"iterm2"`, `"kitty"`, or `"ghostty"`.

A [mod's `Image`](/docs/en/plugins/mods/gallery#image-and-client) needs the `allow-passthrough` and `focus-events` lines, along with the other [requirements for drawing inside tmux](/docs/en/plugins/mods/gallery#draw-an-image-inside-tmux). After you add the lines, also detach from tmux, attach again, and restart Claude Code.

## Fix Backspace deleting a whole word on Windows

On Windows, Claude Code reads a Backspace that arrives as `^H` as Ctrl+Backspace, which [deletes the previous word](/docs/en/interactive-mode#text-editing), except when `TERM_PROGRAM` is `mintty` or `TERM` is `cygwin`. On macOS and Linux, Claude Code reads it as plain Backspace.

If each press of Backspace deletes a whole word, your terminal sends `^H` for plain Backspace. Set [`CLAUDE_CODE_BS_AS_CTRL_BACKSPACE=0`](/docs/en/env-vars). Backspace and Ctrl+H then erase one character each. If Ctrl+Backspace erases only one character on macOS or Linux because your terminal sends `^H` for it, set the variable to `1` instead.

## Match the color theme

Use the `/theme` command, or the theme picker in `/config`, to choose a Claude Code theme that matches your terminal. Selecting the auto option detects your terminal's light or dark background, so the theme follows OS appearance changes whenever your terminal does. Claude Code does not control the terminal's own color scheme, which is set by the terminal application.

To customize what appears at the bottom of the interface, configure a [custom status line](/docs/en/statusline) that shows the current model, working directory, git branch, or other context.

### Create a custom theme

In addition to the built-in presets, `/theme` lists any custom themes you have defined and any themes contributed by installed [plugins](/docs/en/plugins/components#themes-and-output-styles). Select **New custom theme…** at the end of the list to create one interactively: you name the theme, then pick individual color tokens to override. Press `Ctrl+E` while a custom theme is highlighted to edit it.

Each custom theme is a JSON file in `~/.claude/themes/`. The filename without the `.json` extension is the theme's slug, and selecting the theme stores `custom:<slug>` as your theme preference. The file has three optional fields:

| Field | Type | Description |
| :- | :- | :- |
| `name` | string | Display label shown in `/theme`. Defaults to the filename slug |
| `base` | string | Built-in preset the theme starts from: `dark`, `light`, `dark-daltonized`, `light-daltonized`, `dark-ansi`, or `light-ansi`. Defaults to `dark` |
| `overrides` | object | Map of color token names to color values. Tokens not listed here fall through to the base preset |

Color values accept `#rrggbb`, `#rgb`, `rgb(r,g,b)`, `ansi256(n)`, or `ansi:<name>` where `<name>` is one of the 16 standard ANSI color names such as `red` or `cyanBright`. Unknown tokens and invalid color values are ignored.

The following example defines a theme that keeps the dark preset but recolors the prompt accent, error text, and success text:

```json ~/.claude/themes/dracula.json theme={null}
{
  "name": "Dracula",
  "base": "dark",
  "overrides": {
    "claude": "#bd93f9",
    "error": "#ff5555",
    "success": "#50fa7b"
  }
}
```

Claude Code watches `~/.claude/themes/` and reloads when a file is added or changed, so edits made in your editor apply to a running session without a restart. If your first theme file doesn't appear in `/theme`, restart Claude Code once.

The reference below covers the tokens you can set in `overrides`. The interactive editor in `/theme` shows the same tokens with a live preview, plus a few single-purpose accents such as onboarding screen colors that are omitted here.

> [accordion] Color token reference
>
> The following example combines tokens from several of the groups below: the brand accent, the plan mode border, the diff backgrounds, and the message background.
>
> ```json ~/.claude/themes/midnight.json theme={null}
> {
>   "name": "Midnight",
>   "base": "dark",
>   "overrides": {
>     "claude": "#a78bfa",
>     "planMode": "#38bdf8",
>     "diffAdded": "#14532d",
>     "diffRemoved": "#7f1d1d",
>     "userMessageBackground": "#1e1b4b"
>   }
> }
> ```
>
> #### Text and accent colors
>
> Control the primary brand accent and the foreground text shades used throughout the interface.
>
> | Token | Controls |
> | :- | :- |
> | `claude` | Primary brand accent, used for the spinner and assistant label |
> | `text` | Default foreground text |
> | `inverseText` | Text drawn on top of a colored background, such as status badges |
> | `inactive` | Secondary text such as hints, timestamps, and disabled items |
> | `subtle` | Faint borders, dividers, and symbols |
> | `suggestion` | Autocomplete suggestions and selection highlight in pickers |
> | `permission` | Permission prompt borders |
> | `remember` | Memory and `CLAUDE.md` indicators |
>
> #### Status colors
>
> Signal success, failure, and warning states across messages and indicators.
>
> | Token | Controls |
> | :- | :- |
> | `success` | Success messages and passing checks |
> | `error` | Error messages and failures |
> | `warning` | Warnings, caution messages, and the auto mode indicator |
> | `merged` | Merged pull request status |
>
> #### Input box and mode indicators
>
> Set the input box border color and the accent shown while a permission mode or indicator is active.
>
> | Token | Controls |
> | :- | :- |
> | `promptBorder` | Input box border |
> | `planMode` | Plan mode accent and plan messages |
> | `autoAccept` | Accept-edits mode accent |
> | `bashBorder` | Input box border when entering a `!` shell command |
> | `ide` | IDE connection indicator |
> | `fastMode` | Fast mode indicator |
> | `effortUltra` | The `ultracode` tag on the input box border while [ultracode](/docs/en/model-config#adjust-effort-level) is on |
>
> #### Diff rendering
>
> Color added and removed code in file edits and reviews.
>
> | Token | Controls |
> | :- | :- |
> | `diffAdded` | Background of added lines |
> | `diffRemoved` | Background of removed lines |
> | `diffAddedDimmed` | Background of added lines in the dimmed diff shown after you reject an edit |
> | `diffRemovedDimmed` | Background of removed lines in the dimmed diff shown after you reject an edit |
> | `diffAddedWord` | Word-level highlight within an added line |
> | `diffRemovedWord` | Word-level highlight within a removed line |
>
> #### Fullscreen mode
>
> Claude Code uses `userMessageBackgroundHover`, `selectionBg`, and `composerSidebarBackground` only in [fullscreen rendering mode](/docs/en/fullscreen). It paints `userMessageBackground`, `bashMessageBackgroundColor`, and `memoryBackgroundColor` in both the default and fullscreen renderers.
>
> | Token | Controls |
> | :- | :- |
> | `userMessageBackground` | Background behind your messages in the transcript |
> | `userMessageBackgroundHover` | Background behind a message while hovered or expanded |
> | `bashMessageBackgroundColor` | Background behind `!` shell command entries in the transcript |
> | `memoryBackgroundColor` | Background behind `#` memory entries in the transcript |
> | `selectionBg` | Background of text selected with the mouse |
> | `composerSidebarBackground` | Background of the panel beside the conversation, such as the [diff panel](/docs/en/fullscreen#watch-your-changes-in-the-diff-panel) or a [mod's pane](/docs/en/plugins/mods/interface) |
>
> #### Usage meter and speaker labels
>
> Adjust the bar shown in the `/usage` view and the labels that distinguish your messages from Claude's.
>
> | Token | Controls |
> | :- | :- |
> | `rate_limit_fill` | Filled portion of the usage meter |
> | `rate_limit_empty` | Unfilled portion of the usage meter |
> | `briefLabelYou` | Color of the `You` label on your messages |
> | `briefLabelClaude` | Color of the `Claude` label on assistant messages |
>
> #### Shimmer variants and subagent colors
>
> Several tokens have a paired shimmer variant that supplies the lighter color used in the spinner's animated gradient. Override the shimmer alongside its base token if the animation looks mismatched.
>
> * `claude` and `claudeShimmer`
> * `warning` and `warningShimmer`
> * `permission` and `permissionShimmer`
> * `promptBorder` and `promptBorderShimmer`
> * `inactive` and `inactiveShimmer`
> * `fastMode` and `fastModeShimmer`
>
> Each [subagent](/docs/en/sub-agents) and parallel task is shown in one of eight named colors so you can tell them apart in the transcript. The token names follow the pattern `<color>_FOR_SUBAGENTS_ONLY`, where `<color>` is `red`, `blue`, `green`, `yellow`, `purple`, `orange`, `pink`, or `cyan`. Override these to change what each named color looks like. For example, a subagent with `color: blue` in its definition is drawn using the `blue_FOR_SUBAGENTS_ONLY` value.
>
> When [`ultrathink`](/docs/en/model-config#use-ultrathink-for-one-off-deep-reasoning) can raise a turn's effort, Claude Code renders the word in the prompt input with a seven-color rainbow gradient. The token names follow the pattern `rainbow_<color>` and `rainbow_<color>_shimmer`, where `<color>` is `red`, `orange`, `yellow`, `green`, `blue`, `indigo`, or `violet`.

## Switch to fullscreen rendering

In [screen reader mode](/docs/en/accessibility), this section doesn't apply. Claude Code always renders as plain scrolling text except in attached [background sessions](/docs/en/agent-view), and if you run `/tui fullscreen` in any other session, Claude Code prints an explanation instead of switching.

If the display flickers or the scroll position jumps while Claude is working, switch to [fullscreen rendering mode](/docs/en/fullscreen). In this mode you scroll with the mouse or PageUp inside Claude Code rather than with your terminal's native scrollback; see the [fullscreen page](/docs/en/fullscreen#search-and-review-the-conversation) for how to search and copy.

If flicker is the only problem and your terminal supports synchronized output but isn't auto-detected, such as Emacs `eat`, set [`CLAUDE_CODE_FORCE_SYNC_OUTPUT=1`](/docs/en/env-vars) to stop the flicker without changing renderers.

Run `/tui fullscreen` to switch and save the preference. Your conversation relaunches intact and future sessions start in fullscreen unless a [fullscreen start fails](/docs/en/fullscreen#fullscreen-renderer-didnt-finish-starting). You can also set the `CLAUDE_CODE_NO_FLICKER` environment variable before starting Claude Code:

```bash Bash and Zsh theme={null}
CLAUDE_CODE_NO_FLICKER=1 claude
```

```powershell PowerShell theme={null}
$env:CLAUDE_CODE_NO_FLICKER = "1"; claude
```

```json ~/.claude/settings.json theme={null}
{
  "env": {
    "CLAUDE_CODE_NO_FLICKER": "1"
  }
}
```

## Cap response width in wide terminals

In a wide terminal, each line of prose in Claude's responses runs the full width of the window. To wrap the prose at a set number of columns instead, set [`maxProseWidth`](/docs/en/settings-reference#maxprosewidth) in your settings.

## Paste large content

When you paste more than 800 characters or more than three lines into the prompt, Claude Code collapses the input to a placeholder such as `[Pasted text #1 +120 lines]` so the input box stays usable, and still sends the full content when you submit. For very large inputs such as entire files or long logs, write the content to a file and ask Claude to read it instead of pasting. The conversation transcript stays readable and Claude can refer to the file by path in later turns. The VS Code integrated terminal can also drop characters from very large pastes before they reach Claude Code, so use a file there.

If the paste carries [invisible Unicode characters](/docs/en/interactive-mode#invisible-characters-in-prompts), Claude Code removes them when you press Enter.

### How Claude treats pasted text

When you submit, Claude sees the content behind each `[Pasted text #N]` placeholder marked as text you pasted from somewhere else rather than typed. Pastes can reach Claude unmarked, such as in your [first session after an install](/docs/en/env-vars#first-session-after-an-install-or-upgrade).

### Delete and restore a collapsed paste

When you delete with a word or line shortcut such as `Ctrl+W` or `Ctrl+K`, or with a vim delete through an `f`/`t` motion such as `df]`, and the deleted range reaches inside a `[Pasted text #N]` placeholder, Claude Code removes the placeholder whole. To restore it, paste the deletion back with [`Ctrl+Y`](/docs/en/interactive-mode#text-editing) after a word or line shortcut, or with [`p` in NORMAL mode](/docs/en/interactive-mode#editing-normal-mode) after a vim delete.

### Recall a prompt that had pasted text

Claude Code keeps the content behind each `[Pasted text #N]` placeholder under `~/.claude/paste-cache/`, so when you recall a prompt from [command history](/docs/en/interactive-mode#command-history) and resubmit it, the full pasted content is sent again, including in a later session.

Cache files older than [`cleanupPeriodDays`](/docs/en/settings-reference#cleanupperioddays) are deleted under the [retention sweep rules](/docs/en/claude-directory#cleaned-up-automatically), so a recalled prompt can reference pasted text that no longer exists. When you submit such a prompt, Claude Code doesn't send the literal `[Pasted text #N]` string, and shows a notification naming the missing paste:

* In a plain prompt with text remaining, Claude Code removes the placeholder and sends the remaining text.
* In a [shell mode](/docs/en/interactive-mode#shell-mode-with-prefix) command or a `/` command, where the removal would change what runs, and in any prompt the removal leaves empty, Claude Code cancels the submission and keeps the original text in the input, with the placeholder still in it. Delete the placeholder or edit the command, then resubmit.

## Edit prompts with Vim keybindings

Claude Code includes a Vim-style editing mode for the prompt input. Enable it through `/config` → Editor mode, or by setting [`editorMode`](/docs/en/settings-reference#editormode) to `"vim"` in `~/.claude/settings.json`. Set Editor mode back to `normal` to turn it off.

Vim mode supports a subset of NORMAL- and VISUAL-mode motions and operators, such as `hjkl` navigation, `v`/`V` selection, and `d`/`c`/`y` with text objects. See the [Vim editor mode reference](/docs/en/interactive-mode#vim-editor-mode) for the full key table.

Vim motions aren't remappable through the keybindings file. To map a two-key INSERT-mode sequence such as `jj` to Escape, set [`vimInsertModeRemaps`](/docs/en/interactive-mode#remap-insert-mode-key-sequences) in your user settings.

Pressing Enter still submits your prompt in INSERT mode, unlike standard Vim. Use `o` or `O` in NORMAL mode, or Ctrl+J, to insert a newline instead.

## Related resources

* [Interactive mode](/docs/en/interactive-mode): full keyboard shortcut reference and the Vim key table
* [Keybindings](/docs/en/keybindings): remap Claude Code shortcuts, including Enter and Shift+Enter
* [Fullscreen rendering](/docs/en/fullscreen): details on scrolling, search, and copy in fullscreen mode
* [Hooks guide](/docs/en/hooks-guide): more Notification hook examples for Linux and Windows
* [Troubleshooting](/docs/en/troubleshooting): fixes for issues outside terminal configuration