# Tools reference
Source: https://code.claude.com/docs/en/tools-reference

Reference for the tools Claude Code can use, including permission rule formats and per-tool behavior.

Claude Code has access to a set of built-in tools that help it understand and modify your codebase. The tool names are the exact strings you use in [permission rules](/docs/en/permissions#tool-specific-permission-rules), [subagent tool lists](/docs/en/sub-agents#restrict-which-tools-a-subagent-can-use), and [hook matchers](/docs/en/hooks#matcher-patterns).

To control which tools Claude can use and when it asks first, configure [permission rules](/docs/en/permissions#tool-specific-permission-rules) in your settings, [hooks](/docs/en/hooks), or a [subagent's tool list](/docs/en/sub-agents#supported-frontmatter-fields). See [Configure tools with permission rules and hooks](#configure-tools-with-permission-rules-and-hooks) for each place that accepts a tool name.

To add custom tools, connect an [MCP server](/docs/en/mcp). To extend Claude with reusable prompt-based workflows, write a [skill](/docs/en/skills), which runs through the existing `Skill` tool rather than adding a new tool entry.

The following table lists the built-in tools and what each one does:

| Tool | Description |
| :- | :- |
| `Agent` | Spawns a [subagent](/docs/en/sub-agents) with its own context window to handle a task. With [agent teams](/docs/en/agent-teams) enabled, a call that carries a `name` can launch a [teammate](/docs/en/agent-teams#how-claude-starts-agent-teams) instead. See [Agent tool behavior](#agent-tool-behavior) |
| `Artifact` | Publishes an HTML file to claude.ai as an [artifact](/docs/en/artifacts): a private, interactive page. You can share it with a public link, or inside your organization on Team and Enterprise plans, where public sharing requires an Owner to [enable it](/docs/en/artifacts#control-public-sharing). Requires a Pro, Max, Ultra, Team, or Enterprise plan and `/login` authentication; see [Availability](/docs/en/artifacts#availability) |
| `AskUserQuestion` | Asks multiple-choice questions to gather requirements or clarify ambiguity. Questions stay open until you answer them by default. See [AskUserQuestion tool behavior](#askuserquestion-tool-behavior) |
| `Bash` | Executes shell commands in your environment. See [Bash tool behavior](#bash-tool-behavior) |
| `CodeHost` | Posts a comment, resolves a thread, or re-runs a failed GitLab or Azure DevOps check, under your name. Available during a [`/ship` or `/steward` watch](/docs/en/ship-command#what-claude-does-during-a-watch) on GitLab, Bitbucket, or Azure DevOps, except a [limited watch](/docs/en/ship-command-troubleshooting#your-session-has-a-limited-watch). Requires Claude Code v2.1.348 or later |
| `CronCreate` | Schedules a recurring or one-shot prompt within the current session. See [session-scoped scheduled tasks](/docs/en/scheduled-tasks) |
| `CronDelete` | Cancels a session-scoped scheduled task by ID |
| `CronList` | Lists all session-scoped scheduled tasks |
| `Edit` | Makes targeted edits to specific files. See [Edit tool behavior](#edit-tool-behavior) |
| `EndConversation` | Ends the session, in rare cases of sustained abusive input or when you ask Claude to end the session and then confirm. See [EndConversation tool behavior](#endconversation-tool-behavior) |
| `EnterPlanMode` | Has Claude design an approach before coding, in plan mode or [a sidebar](/docs/en/permission-modes#plan-in-a-sidebar) |
| `EnterWorktree` | Creates an isolated [git worktree](/docs/en/worktrees) and switches into it, or switches into an existing worktree. See [EnterWorktree tool behavior](#enterworktree-tool-behavior) |
| `ExitPlanMode` | Presents a plan for approval and exits plan mode |
| `ExitWorktree` | Exits a worktree session, keeps or removes the worktree, and returns to the original directory. In [Manual mode](/docs/en/permission-modes#available-modes) on v2.1.327 or later, asks before removing a worktree that has unpushed commits or files that `git status` lists. Not available to subagents that already run in their own working directory, such as with [`isolation: worktree`](/docs/en/sub-agents#supported-frontmatter-fields) |
| `Glob` | Finds files based on pattern matching. Absent by default on macOS, Linux, and WSL. See [Glob tool behavior](#glob-tool-behavior) |
| `Grep` | Searches for patterns in file contents. Absent by default on macOS, Linux, and WSL. See [Grep tool behavior](#grep-tool-behavior) |
| `ListAgents` | Lists the agents and sessions Claude can message with `SendMessage`. Backs the `/list-agents` command. See [which sessions Claude can reach](/docs/en/cross-session-messaging#see-which-sessions-claude-can-reach). Appears only in sessions where [cross-session messaging is enabled](/docs/en/cross-session-messaging#availability) |
| `ListConnectors` | Lists installed [claude.ai connectors](/docs/en/mcp#use-mcp-servers-from-claude-ai). [Cloud sessions](/docs/en/claude-code-on-the-web) only |
| `ListMcpResourcesTool` | Lists resources exposed by connected [MCP servers](/docs/en/mcp). Excludes [MCP Apps UI resources](/docs/en/mcp#reference-mcp-resources), which are pages for a host application to render |
| `ListPlugins` | Lists the [plugins enabled for your claude.ai account](/docs/en/plugins/loading#synced-plugins). Requires a [cloud session](/docs/en/claude-code-on-the-web) or the [desktop app](/docs/en/desktop). Not available on [third-party providers](/docs/en/third-party-integrations) |
| `ListSkills` | Lists the [skills enabled for your claude.ai account](/docs/en/skills#how-synced-skills-behave). Available in the same sessions as `ListPlugins` |
| `LSP` | Code intelligence via language servers: jump to definitions, find references, report type errors and warnings. See [LSP tool behavior](#lsp-tool-behavior) |
| `McpEvents` | Lists the events that connected MCP servers offer and subscribes to one. See [MCP events](/docs/en/mcp#mcp-events) |
| `Monitor` | Runs a command in the background and feeds each output line back to Claude, so it can react to log entries, file changes, or polled status mid-conversation. Can also open a WebSocket and treat each incoming message as an event. See [Monitor tool](#monitor-tool) |
| `NotebookEdit` | Modifies Jupyter notebook cells. See [NotebookEdit tool behavior](#notebookedit-tool-behavior) |
| `PowerShell` | Executes PowerShell commands natively. See [PowerShell tool](#powershell-tool) for availability |
| `propose_skills` | Shows a card of proposed skills for you to review and save to your claude.ai account. Available in some [Projects](/docs/en/claude-projects) and cloud [Cowork](https://claude.com/docs/cowork/overview) sessions |
| `PushNotification` | Sends a desktop notification from a local session, and a phone push with [Remote Control](/docs/en/remote-control) or in a [cloud session](/docs/en/claude-code-on-the-web). By default, the tool isn't available in local sessions on Amazon Bedrock, Claude Platform on AWS, Google Cloud's Agent Platform, or Microsoft Foundry |
| `Read` | Reads the contents of files. In Manual mode, asks before reading most files outside your [working directories](/docs/en/permissions#working-directories). See [Read tool behavior](#read-tool-behavior) |
| `ReadMcpResourceTool` | Reads a specific MCP resource by URI |
| `ReadNotifications` | Reads [MCP events](/docs/en/mcp#mcp-events) and the notifications queued for a [cloud](/docs/en/claude-code-on-the-web) or [Remote Control](/docs/en/remote-control) session |
| `RemoteTrigger` | Creates, updates, runs, and lists [cloud scheduled tasks](/docs/en/routines), formerly routines, on claude.ai. Backs the `/schedule` command. Creating, changing, or running a task needs permission on Claude Code v2.1.317 or later. The [`RemoteTrigger` input reference](/docs/en/agent-sdk/typescript#remotetrigger) documents its actions and the organization policies that remove the tool. Requires a Pro, Max, Ultra, Team, or Enterprise plan. Not available on Amazon Bedrock, Claude Platform on AWS, Google Cloud's Agent Platform, or Microsoft Foundry |
| `REPL` | Runs the JavaScript that Claude writes in [Code Mode](/docs/en/code-mode). Available only when Code Mode is on. For how Claude Code checks the tool calls in that code, see [Permission checks](/docs/en/code-mode#permission-checks) |
| `ReportFindings` | Reports code-review findings as a structured list, with a file, summary, and failure scenario per finding, so Claude Code can render them. Claude calls it when active code-review instructions tell it to. Claude can also give a finding an optional `category` slug, such as `correctness` or `test-coverage` |
| `ScheduleWakeup` | Reschedules the next iteration of a [self-paced `/loop`](/docs/en/scheduled-tasks#let-claude-choose-the-interval). Claude calls this at the end of each iteration to pick when the next one runs, between one minute and one hour out. To end the loop instead, Claude calls it with `stop: true`, which cancels the pending wakeup. The pending wakeup appears in `session_crons` in [Stop hook input](/docs/en/hooks#stop-input) |
| `SearchMcpRegistry` | Searches for claude.ai connectors by keyword. Cloud sessions only |
| `SearchPlugins` | Searches your claude.ai plugin catalog. Available in the same sessions as `ListPlugins` |
| `SearchSkills` | Searches claude.ai skills. Available in the same sessions as `ListPlugins` |
| `SendFeedback` | Removed on December 7, 2026. Previously drafted feedback reports for you to review and send. See [SendFeedback tool behavior](#sendfeedback-tool-behavior) |
| `SendMessage` | Sends a message to an [agent team](/docs/en/agent-teams) teammate, a [subagent that Claude resumes](/docs/en/sub-agents#resume-subagents) by agent ID or name, or one of your other Claude Code sessions. See [cross-session messaging](/docs/en/cross-session-messaging) for which sessions Claude can reach |
| `SendUserFile` | Delivers files from the session, such as a generated report, diagram, or screenshot, to the Claude app with an optional caption. Requires the [desktop app](/docs/en/desktop), [Remote Control](/docs/en/remote-control), or a [cloud session](/docs/en/claude-code-on-the-web). With Remote Control or in a cloud session, files pass through Anthropic-hosted infrastructure. Off in most sessions on [third-party providers](/docs/en/third-party-integrations) |
| `ShareOnboardingGuide` | Uploads `ONBOARDING.md` and returns a share link teammates can open in Claude Code. Called from `/team-onboarding` after the guide is written. Available to claude.ai subscribers on Team and Enterprise plans |
| `Skill` | Executes a [skill](/docs/en/skills#control-who-invokes-a-skill). Can ask for your approval before running a skill that sets `allowed-tools`, `disallowed-tools`, or `hooks`, or a [skill from an MCP server](/docs/en/mcp#approvals-for-mcp-skills) |
| `SubagentHandback` | Delivers a subagent's final report to whichever conversation receives that subagent's result. Provided only in [auto mode](/docs/en/permission-modes#eliminate-prompts-with-auto-mode), to most subagents other than [forks](/docs/en/sub-agents#fork-the-current-conversation). The classifier reviews the report before it's delivered. Requires Claude Code v2.1.271 or later |
| `SuggestConnectors` | Suggests connectors from `SearchMcpRegistry` results. Cloud sessions only |
| `SuggestPluginInstall` | Shows a [card of suggested plugins](/docs/en/claude-code-on-the-web#plugin-suggestions-in-the-conversation) you can add. Available in the same sessions as `ListPlugins` |
| `SuggestSkills` | Shows a card of claude.ai skills you can add. Available in the same sessions as `ListPlugins` |
| `TaskCreate` | Creates a new task in the task list. Provided by default only on the models listed under [Task tool availability](#task-tool-availability), and on other models when you opt in |
| `TaskGet` | Retrieves details for a specific task. Provided by default only on the models listed under [Task tool availability](#task-tool-availability), and on other models when you opt in |
| `TaskList` | Lists all tasks with their current status. Provided by default only on the models listed under [Task tool availability](#task-tool-availability), and on other models when you opt in |
| `TaskOutput` | Removed in v2.1.277. Previously retrieved output from a background task; Claude reads a background task's [output file](/docs/en/interactive-mode#how-backgrounding-works) with `Read` instead |
| `TaskStop` | Stops a running background task by ID. It also accepts an [agent-team teammate](/docs/en/agent-teams) or a named background agent by agent ID or name. When no task matches the ID, the error lists the running background agents by ID and description, including agents that another agent spawned |
| `TaskUpdate` | Updates task status, dependencies, details, or deletes tasks. Provided by default only on the models listed under [Task tool availability](#task-tool-availability), and on other models when you opt in |
| `TodoWrite` | Manages the session task checklist. Disabled by default in favor of `TaskCreate`, `TaskGet`, `TaskList`, and `TaskUpdate`. Set `CLAUDE_CODE_ENABLE_TASKS=0` to re-enable it in [sessions that have the task-tracking tools](#task-tool-availability) |
| `ToolSearch` | Searches for and loads deferred tools when [tool search](/docs/en/mcp#scale-with-mcp-tool-search) is enabled |
| `WaitForMcpServers` | Waits for one or more [MCP servers](/docs/en/mcp) that are still connecting in the background, so a request can use their tools without restarting the session. Only appears when [tool search](/docs/en/mcp#scale-with-mcp-tool-search) is disabled, since `ToolSearch` handles the wait when it's enabled |
| `WebFetch` | Fetches content from a specified URL. See [WebFetch tool behavior](#webfetch-tool-behavior) |
| `WebSearch` | Performs web searches. See [WebSearch tool behavior](#websearch-tool-behavior) |
| `Workflow` | Runs a [dynamic workflow](/docs/en/workflows): a script that orchestrates many subagents in the background and returns one consolidated result |
| `Write` | Creates or overwrites files. See [Write tool behavior](#write-tool-behavior) |
| `mcp__claude-artifacts__*` | Publish, update, and read [artifacts](/docs/en/artifacts). A [bare `Artifact`](/docs/en/permissions#match-all-uses-of-a-tool) deny or ask rule still applies when Claude calls these tools instead of `Artifact` |

## Configure tools with permission rules and hooks

For the most part, Claude decides when to use these tools and you don't need to name them yourself when interacting with Claude. You reference tool names directly when defining permissions and other configuration:

* in [`permissions.allow`](/docs/en/settings-reference#permissions-allow) and [`permissions.deny`](/docs/en/settings-reference#permissions-deny) in settings, and the `/permissions` interface
* in the `--allowedTools` and `--disallowedTools` [CLI flags](/docs/en/cli-reference#cli-flags). Use the `--allowedTools` flag to [pre-approve tools in a script](/docs/en/headless#auto-approve-tools)
* in the Agent SDK's [`allowedTools` and `disallowedTools`](/docs/en/agent-sdk/permissions#allow-and-deny-rules) options
* in a [skill's `allowed-tools`](/docs/en/skills#frontmatter-reference) frontmatter

All of these accept the same rule format, `ToolName(specifier)`. The specifier depends on the tool, and several tools share a format:

| Rule format | Applies to | Details |
| :- | :- | :- |
| `Bash(npm run *)` | Bash, Monitor | [Command pattern matching](/docs/en/permissions#bash) |
| `PowerShell(Get-ChildItem *)` | PowerShell | [Command pattern matching](/docs/en/permissions#powershell) |
| `Read(~/secrets/**)` | Read, Grep, Glob, LSP | [Path pattern matching](/docs/en/permissions#read-and-edit) |
| `Edit(/src/**)` | Edit, Write, NotebookEdit | [Path pattern matching](/docs/en/permissions#read-and-edit) |
| `Skill(deploy *)` | Skill | [Skill name matching](/docs/en/skills#restrict-claude’s-skill-access) |
| `Agent(Explore)` | Agent | [Subagent type matching](/docs/en/permissions#agent-subagents) |
| `WebFetch(domain:example.com)` | WebFetch | [Domain matching](/docs/en/permissions#webfetch) |
| `WebSearch` | WebSearch | No specifier; allow or deny the tool as a whole |

To [match all uses](/docs/en/permissions#match-all-uses-of-a-tool) of another tool, such as `ExitPlanMode` or `ShareOnboardingGuide`, write its name without parentheses. For narrower deny and ask rules, see [Match by input parameter](/docs/en/permissions#match-by-input-parameter). For a hook's `if` condition, see [which tools accept a pattern](/docs/en/hooks-guide#filter-by-tool-name-and-arguments-with-the-if-field).

An `Edit(...)` allow rule also grants read access to the same path, so you don't need a matching `Read(...)` rule. A `Read(...)` deny rule also blocks the Edit and Write tools on the same path, including creating a new file there, because both tools change content Claude has to be able to read back. For the Write tool, the `Read` deny check requires Claude Code v2.1.228 or later.

Hook `matcher` fields use bare tool names, not the parenthesized rule format. See [matcher patterns](/docs/en/hooks#matcher-patterns) for the matching rules. For the field names each tool passes to `tool_input` in hooks, see the [PreToolUse input reference](/docs/en/hooks#pretooluse-input).

## Agent tool behavior

The Agent tool spawns a subagent in a separate context window. The subagent works through its task autonomously, then returns its result to the parent conversation. The parent doesn't see the subagent's intermediate tool calls or outputs, only that final result. The same tool can also launch a teammate or a fork:

* **Teammate**: with [agent teams](/docs/en/agent-teams) enabled, a call that carries a `name` can launch a [teammate](/docs/en/agent-teams#how-claude-starts-agent-teams) instead, which reports back through team messages rather than by returning a result
* **Fork**: wherever [fork mode](/docs/en/sub-agents#turn-fork-mode-on-or-off) is on, the tool can launch a [forked subagent](/docs/en/sub-agents#fork-the-current-conversation), which inherits the full parent conversation instead of starting fresh

To cap how many turns a subagent runs, set `maxTurns` in the [subagent definition](/docs/en/sub-agents#supported-frontmatter-fields).

Which tools a non-fork subagent can use depends on the `tools` and `disallowedTools` fields in the [subagent definition](/docs/en/sub-agents):

* **Neither field set**: the subagent inherits every [tool available to subagents](/docs/en/sub-agents#available-tools).
* **`tools` only**: the subagent gets the listed tools. With [`memory`](/docs/en/sub-agents#enable-persistent-memory) enabled, it also gets Read, Write, and Edit.
* **`disallowedTools` only**: the subagent can't use the listed tools.
* **Both set**: `disallowedTools` takes precedence. A tool listed in both is removed.

In every case, the resolved set is limited to the [tools available to subagents](/docs/en/sub-agents#available-tools): a tool that isn't available to subagents is never granted, even when listed in `tools`. Where the conditions in the `SubagentHandback` tools-table entry hold, Claude Code also gives the subagent that tool, even if you leave it out of `tools` or list it in `disallowedTools`.

If no entry in `tools` matches a usable tool, see [Agent would be spawned with zero tools](/docs/en/errors#agent-would-be-spawned-with-zero-tools).

Launching the subagent doesn't itself prompt for permission. Claude Code checks the subagent's own tool calls against your permission rules as it runs.

Where you see a subagent's permission prompts depends on whether it runs in the foreground or the background. Claude Code runs subagents in the background by default, apart from the [cases that run in the foreground](/docs/en/sub-agents#run-subagents-in-foreground-or-background).

* **Foreground subagents** show the same permission prompts you would see in the main conversation, at the moment each tool call happens.
* **Background subagents** surface permission prompts in your main session. The prompt names which subagent is asking, and pressing Esc denies that one tool call without stopping the subagent.

To [limit what a subagent can reach](/docs/en/sub-agents#control-subagent-capabilities) in the first place, narrow its `tools` field, for example by leaving Bash off the list, or set deny rules in your settings.

## AskUserQuestion tool behavior

Claude uses `AskUserQuestion` to ask you multiple-choice questions when it needs a decision or a clarification. Answer by picking an option, or type your own text through the `Other` row.

### Question auto-continue timeout

Questions stay open until you answer them. If you want a question you leave unanswered to eventually close and let Claude continue without you, set the [`askUserQuestionTimeout`](/docs/en/settings-reference#askuserquestiontimeout) setting to `60s`, `5m`, or `10m`, either in your user `settings.json` or from the **Question auto-continue timeout** row in `/config`.

After a question sits that long with no input, the dialog closes on its own: it submits any options you'd already selected and tells Claude you may be away from your keyboard, so Claude proceeds on its own judgment and can re-ask later. You see a countdown for the last 20 seconds. Press any key to restart the timer. While your terminal reports that its window is focused, the timer doesn't count down.

> [!NOTE]
>
> A question Claude asks in a [background session](/docs/en/agent-view), in [screen reader mode](/docs/en/accessibility), or while the session is connected to [Remote Control](/docs/en/remote-control) waits until you answer it. The timeout applies only to `AskUserQuestion`'s multiple-choice questions.

## Bash tool behavior

The Bash tool lets Claude run shell commands, such as builds, tests, and `git` commands. Separate commands don't share a shell process, so only [some state persists between them](#what-persists-between-commands).

You can change the limits on commands and how they run:

* If a command times out or its output is cut off, check the [timeout and output limits](#timeout-and-output-limits)
* For a long-running process such as a dev server, Claude can start a [background command](#background-commands)
* To cap the memory that commands can use, set a [memory limit on Linux and WSL](#memory-limit-on-linux-and-wsl)
* If you audit the processes that Claude Code starts, see how it runs [read-only commands on Windows](#read-only-commands-on-windows)

### What persists between commands

Claude's working directory and the setup from your shell startup file can persist between Bash commands:

* **Working directory**: when Claude runs `cd` in the main session, the new directory carries over to later Bash commands only if that command exited 0 and wasn't left running in the background. The command must also end inside the project directory or an [additional working directory](/docs/en/permissions#working-directories).
  * By default, if that command ends outside those directories, Claude Code resets to the project directory and appends `Shell cwd was reset to <dir>` to the tool result.
  * To disable this carry-over, set `CLAUDE_BASH_MAINTAIN_PROJECT_WORKING_DIR=1`.
* **Shell setup**: Claude Code sources your shell's `~/.zshrc` or `~/.bashrc` in a non-interactive shell. Bash commands use the aliases, functions, and shell options it captures there.

An environment variable that one command sets with `export` isn't available in the next.

Activate your virtualenv or conda environment before launching Claude Code. To make environment variables persist across Bash commands, set [`CLAUDE_ENV_FILE`](/docs/en/env-vars) to a shell script before launching Claude Code, or use a [SessionStart hook](/docs/en/hooks#persist-environment-variables) to populate it dynamically.

### Timeout and output limits

Each foreground command runs under a timeout. When Claude wants longer than the default for a command, it passes the `timeout` parameter with that call.

To change the foreground timeout, set these [environment variables](/docs/en/env-vars) in milliseconds:

* `BASH_DEFAULT_TIMEOUT_MS`: the timeout when Claude passes none, two minutes by default
* `BASH_MAX_TIMEOUT_MS`: the ceiling that caps the timeout Claude requests, ten minutes by default. If `BASH_DEFAULT_TIMEOUT_MS` is larger, its value is the ceiling.

The [PowerShell tool](#powershell-tool) follows the same timeout rules and reads the same two variables. Background commands in unattended sessions have a separate [time limit](#time-limit-for-background-commands).

#### Output limits

Claude Code limits how much of a command's output reaches Claude inline, with one limit for a valid result and another for a failure:

| Result | What Claude gets |
| :- | :- |
| Valid | Inline up to roughly 30,000 characters by default. Past that, the path of a file saved to the session directory and truncated past 64 MiB, plus a preview. In a local session, the preview is up to 2,000 characters. Claude can read or search the file for the rest |
| Failure | Inline up to roughly 10,000 characters. Past that, a head-and-tail excerpt of that size, with no file path |

A command that exits 0 is a valid result. In the Bash tool, exit code 1 can count as valid only for these commands:

* `grep`, `rg`, `egrep`, `fgrep`, and `git grep`
* `find`
* `diff` and `git diff`
* `test` and `[`

To let Claude see further into long output, such as a verbose build or a full test-suite log, change one of these:

* **Valid result**: set the [`bashOutputMaxChars`](/docs/en/settings-reference#bashoutputmaxchars) setting to the number of characters Claude receives inline, up to 128,000.
* **Failure**: outside [cloud sessions](/docs/en/claude-code-on-the-web), raise the [`BASH_MAX_OUTPUT_LENGTH`](/docs/en/env-vars) variable, up to 150,000. The excerpt comes from that many characters at the start of the output, 30,000 by default.

If you set both, `bashOutputMaxChars` overrides the variable.

Claude Code stops a command whose output passes 5 GB.

### Background commands

For long-running processes such as dev servers or watch builds, Claude can set `run_in_background: true` to start the command as a background task and continue working while it runs. List and stop background tasks with `/tasks`.

#### When a background command stops

A command that a [foreground subagent](/docs/en/sub-agents#run-subagents-in-foreground-or-background) started stops when that subagent's run ends, whether it finished, failed, or was interrupted. A command that the main conversation or a background subagent started keeps running after a final response, until it exits, is stopped, or reaches its [time limit](#time-limit-for-background-commands).

When you run Claude Code in non-interactive mode with the `-p` flag, it [can wait after the result](/docs/en/headless#background-tasks-at-exit) for a command that the main conversation started. When that `-p` run exits, Claude Code stops the commands that a background subagent started.

#### Time limit for background commands

In a session that runs unattended, such as a run with the `-p` flag, an Agent SDK application, a CI job, or a cloud session, background Bash and PowerShell commands have a time limit. A local session you work in from a terminal, the desktop app, or the VS Code extension has no time limit on background commands.

The time limit counts from the moment the command enters the background:

* A command that Claude starts in the background gets 30 minutes, or the `timeout` Claude passes with `run_in_background`, up to a maximum of 2 hours
* A command that starts in the foreground and then moves to the background at its timeout gets 30 minutes from the move. If Claude asked for a `timeout` past the [foreground ceiling](#timeout-and-output-limits), the command gets the unused part when that's longer, up to 2 hours

In a run with the `-p` flag whose prompt you pass as text rather than with `--input-format stream-json`, both defaults are 10 minutes instead of 30.

When a background command reaches its time limit, Claude Code stops it with the notice `Background command "<description>" was stopped after reaching its background time limit`. Claude can start the command again with a longer `timeout`.

#### Raise the time limit for background commands

To give background Bash and PowerShell commands more time, set the [environment variable](/docs/en/env-vars) for the [time limit](#time-limit-for-background-commands) you want to raise, in milliseconds:

* **30-minute default**: set `BASH_DEFAULT_BACKGROUND_TIMEOUT_MS` above `1800000` to raise it without changing foreground timeouts. To go past 2 hours, also raise the maximum. The variable requires Claude Code v2.1.336 or later.
* **10-minute default in a `-p` run whose prompt you pass as text**: set `BASH_DEFAULT_TIMEOUT_MS` above `600000`
* **2-hour maximum**: set `BASH_MAX_TIMEOUT_MS` above `7200000`

If you raise `BASH_DEFAULT_TIMEOUT_MS` or `BASH_MAX_TIMEOUT_MS`, [foreground timeouts](#timeout-and-output-limits) change too.

#### Foreground commands that move to the background

When a foreground command reaches its timeout, Claude Code can move it to the background.

Setting [`CLAUDE_CODE_DISABLE_BACKGROUND_TASKS=1`](/docs/en/env-vars#variables) or running in [bare mode](/docs/en/headless#start-faster-with-bare-mode) disables auto-backgrounding, so a command that reaches its timeout stops instead.

The result of a command moved to the background states what happened:

* When the timeout triggers the move, the result reports it explicitly: `Command did not complete within its 120s timeout and was moved to the background`, with the seconds matching the timeout that applied, followed by the task ID and the path of the file the output is being written to.
* In an interactive session, a [background subagent's](/docs/en/sub-agents#run-subagents-in-foreground-or-background) command can move after 3 minutes, before its timeout. The result then includes `Command was moved to the background (ID: <id>) after running for 180s`.
* When a command that contains `cd`, `pushd`, `popd`, or `chdir` keeps running in the background, the session's working directory stays the same for later commands. The result states `Session cwd remains <dir>; directory changes made by the backgrounded command do not apply to subsequent commands.`

### Memory limit on Linux and WSL

On Linux and WSL, set [`CLAUDE_CODE_TOOL_MEMORY_LIMIT`](/docs/en/env-vars#variables) to a size such as `4G` to cap the memory that Bash, PowerShell, and [Monitor](#monitor-tool) tool commands can use, so one runaway build can't take the memory the rest of the session needs. Requires Claude Code v2.1.233 or later. Before v2.1.246, Monitor tool commands ran outside the cap.

* Write the size as a number of bytes or with a `K`, `M`, `G`, or `T` suffix. Set `0`, `off`, `false`, `no`, or `none` to turn the cap off. Claude Code ignores any other value it can't read as a size, such as `4e9`.
* Claude Code counts all of a session's Bash, PowerShell, and Monitor commands against the one cap, not each command on its own.
* Claude Code applies the cap with a memory cgroup. When it can't set the cgroup up, commands run without a cap, and the debug log from `claude --debug` says why.
* After the first process Claude Code starts has turned the cap on, or has turned it off because of an off value or a failed cgroup setup, Claude Code holds that result until you relaunch. To apply a changed or removed value, or a fixed setup, launch `claude` again.
* When commands can't stay under the cap, the kernel kills a command.

Claude Code can also count other kinds of processes it starts against the same limit. Set [`CLAUDE_CODE_TOOL_MEMORY_CGROUP_EXCLUDE`](/docs/en/env-vars#variables) to a comma-separated list of the kinds to exempt from the cap; Claude Code applies the cap to every kind not on your list. Set it to `none` to cap every kind, or to `all-new` to cap only Bash, PowerShell, and Monitor tool commands. Requires Claude Code v2.1.246 or later. The kinds you can name:

* `mcp`: local [MCP servers](/docs/en/mcp)
* `lsp`: [language servers](#lsp-tool-behavior)
* `hooks`: [hook](/docs/en/hooks) commands
* `plugin`: commands that [plugins](/docs/en/plugins/overview) run
* `helper`: Claude Code's own helper commands, such as `git`
* `agent`: child Claude Code processes, such as [agent teammates](/docs/en/agent-teams)

Whatever you list, these rules apply:

* **Unknown names**: Claude Code ignores names it doesn't recognize
* **Variable unset**: Claude Code takes the set of other capped kinds from configuration Anthropic delivers from the server, and that set can change over time, so set the variable when you need a set that doesn't change
* **Permission-gating hooks**: even with every kind capped, Claude Code excludes from the cap a hook that can block or change the outcome of an action, and any MCP server that such a hook calls, so the kernel killing a permission-gating hook can't allow the action it was blocking

### Read-only commands on Windows

On Windows, some read-only Bash commands, such as `cat notes.txt | grep TODO`, can run inside Claude Code without starting the programs they name. If your security or audit tools need these commands to run in [Git Bash](/docs/en/setup#set-up-on-windows), set the [`CLAUDE_CODE_DISABLE_IN_PROCESS_SHELL_READS`](/docs/en/env-vars#variables) environment variable to `1`.

## Edit tool behavior

The Edit tool performs exact string replacement. It takes an `old_string` and a `new_string` and replaces the first with the second.

These checks must pass for an edit to apply. Before any of them, a path matched by a [`Read` deny rule](/docs/en/permissions#tool-specific-permission-rules) is refused, including creating a new file there.

* **Read-before-edit**: Claude reads the file in the current conversation before editing it, and a read cut short with a [`PARTIAL view` notice](#large-files) doesn't count. Claude Opus 4.6, Claude Haiku 4.5, and older models always require the read. Newer models can edit an unread file when reading it wouldn't need a permission prompt and the Read tool is available.
* **Match**: `old_string` must appear in the file exactly as written. A single character of whitespace or indentation difference is enough to miss.
* **Uniqueness**: `old_string` must appear exactly once. When it appears more than once, Claude either supplies a longer string with enough surrounding context to pin down one occurrence, or sets `replace_all: true` to replace them all.

A file that changed on disk after Claude last read it can still be edited when `old_string` matches the current content exactly and unambiguously and Claude Code can read the file without prompting. Matching against the file's current content keeps this safe, and the result notes that the file carries other changes so Claude re-reads it before edits that depend on surrounding content. In any other case, such as a stale `old_string` or one that matches more than once without `replace_all`, Claude reads the file again before editing.

Claude can also edit a file without a separate Read after viewing it with a Bash command such as `cat` or `grep`. Those commands are `cat`, `nl`, `bat`, `batcat`, `head`, `tail`, `sed -n 'X,Yp'`, `grep`, `egrep`, `fgrep`, and `rg`, each run on one file with no pipes or redirects. If the command printed none of the file's text, as when a search matches nothing, the read-before-edit check still applies.

When Claude views a file this way, Claude Code also loads any [subdirectory `CLAUDE.md`](/docs/en/memory#how-claude-md-files-load) and [path-scoped rules](/docs/en/memory#path-specific-rules) that apply to that file. See [Read and Edit permission rules](/docs/en/permissions#read-and-edit) for which Bash commands your `Read` and `Edit` deny rules cover.

### Protect read-only files in Perforce

To keep Edit, Write, and NotebookEdit from overwriting read-only files in a Perforce workspace, set [`CLAUDE_CODE_PERFORCE_MODE`](/docs/en/env-vars#variables) to `1`. Those tools then refuse to change read-only files and tell Claude to run `p4 edit` first.

### Non-UTF-8 files

The Edit, Write, and [NotebookEdit](#notebookedit-tool-behavior) tools refuse to change a file that isn't valid UTF-8 and lacks a little-endian UTF-16 byte-order mark. Refused files include non-ASCII text saved in a legacy encoding such as Windows-1252 or Shift-JIS, binary files, and UTF-8 with an invalid byte sequence.

The [error message](/docs/en/errors#file-is-not-valid-utf-8) tells Claude to make the change with a shell command that keeps the file's encoding, or to ask you about converting the file to UTF-8 first. Claude can still replace a refused file by deleting it and creating it again with Write. The new file is UTF-8, so the original encoding is lost.

## EndConversation tool behavior

The EndConversation tool ends the current session. Claude uses it only in two situations:

* When you keep sending abusive messages after Claude gives a clear warning and fails to redirect the conversation
* When you explicitly ask Claude to end the session, then confirm when Claude asks whether you still want to proceed

General frustration, profanity, or a task going badly don't qualify, and neither do requests for harmful content, which Claude declines instead of ending the session. Claude Code follows the same approach as claude.ai, which can [end a rare subset of chats](https://www.anthropic.com/research/end-subset-conversations).

After Claude ends an interactive session, the session locks. New prompts and most commands return `Claude ended this conversation. Start a new session (or /clear) to continue.`, and only `/clear`, `/resume`, `/help`, `/exit`, and `/feedback` still run. Claude Code records the end in the session's transcript, so resuming an ended session restores the lock; the session's history isn't deleted.

Resuming an ended session in [non-interactive mode](/docs/en/headless) with the `-p` flag errors and exits with code 1, so a script doesn't read the ended run as a success.

The tool never prompts for permission, and [PreToolUse hooks](/docs/en/hooks#pretooluse) don't run for it. While any other tool remains, you can't block it either: [deny and ask rules](/docs/en/permissions#tool-specific-permission-rules) naming `EndConversation` have no effect, and neither `--disallowedTools` nor a `--tools` list can remove it. The exemption is deliberate: the tool does nothing except end the conversation, never reading or modifying files or data, and a safeguard of this kind holds only if the session it applies to can't turn it off. When your deny rules remove every other tool and also match `EndConversation`, as `"*"` does, Claude Code removes it too rather than leaving it as the only tool, unless an allow rule names `EndConversation` explicitly. A deny list that removes every other tool without matching `EndConversation` leaves it in place.

[Subagents](/docs/en/sub-agents) never get the tool. Background tasks that share the main conversation's tool list see it, but calling it there ends nothing.

In the CLI, the tool appears only when all of the following are true:

* **Model**: the session's model is Claude Opus 4.8, Claude Sonnet 5, Claude Fable 5, or a later version of one of those families.
* **Surface**: an interactive terminal session, including a `claude` session in an IDE's integrated terminal, which is how the [JetBrains plugin](/docs/en/jetbrains) runs it. The tool isn't available in sessions such as:
  * non-interactive `-p` runs
  * sessions through the [Agent SDK](/docs/en/agent-sdk/overview) TypeScript and Python packages
  * [GitHub Actions](/docs/en/github-actions)
  * [cloud sessions](/docs/en/claude-code-on-the-web)
* **Startup mode**: not a [`--bare`](/docs/en/headless#start-faster-with-bare-mode) session. Bare mode loads only shell and file tools, so the tool is never registered there.
* **Provider**: not available on [Amazon Bedrock](/docs/en/amazon-bedrock), [Claude Platform on AWS](/docs/en/claude-platform-on-aws), [Google Cloud's Agent Platform](/docs/en/google-vertex-ai), or [Microsoft Foundry](/docs/en/microsoft-foundry), or on sessions signed in through a [cloud gateway](/docs/en/claude-apps-gateway).

## EnterWorktree tool behavior

The EnterWorktree tool creates an isolated [git worktree](/docs/en/worktrees) and switches into it. Given a `path`, it switches into an existing worktree instead of creating a new one.

* **Which worktrees `path` can name**: on first entry the target may be a worktree of the current repository. In a repository that contains other repositories, it may also be a worktree of a repository nested inside it. On v2.1.352 or later, a [self-hosted environment](/docs/en/self-hosted-environments) can refuse a nested repository.
* **Paths outside `.claude/worktrees/`**: Claude Code asks for your approval before Claude enters a worktree there, since the session's working directory and write access move to that location.
* **From inside a worktree**: from within a worktree session, only the `path` form is available and the target must be under `.claude/worktrees/` of the session's repository. The same holds for a subagent with a pinned working directory, such as [`isolation: worktree`](/docs/en/sub-agents#supported-frontmatter-fields).
* **When the tool is missing**: once [`permissions.blockWritesOutsideWorkingDirectories`](/docs/en/settings-reference#permissions-blockwritesoutsideworkingdirectories) is on, Claude Code removes `EnterWorktree` and `ExitWorktree` or refuses calls to them. To keep working in worktrees, see [Claude has no `EnterWorktree` tool](/docs/en/worktrees#claude-has-no-enterworktree-tool).

## Glob tool behavior

The Glob tool finds files by name pattern. On Windows, it's part of the default tool set. On macOS, Linux, and WSL, Claude Code leaves Glob and [Grep](#grep-tool-behavior) out of the default tool set, and Claude searches with `find` and `grep` through the Bash tool instead. In Claude's shell those two commands run embedded versions of `bfs` and `ugrep`, and the searches reach your hooks and permission rules as `Bash` calls.

On macOS, Linux, and WSL, you get the Glob and Grep tools back in these cases:

* You name `Glob` or `Grep` in [`--tools` or `--allowedTools`](/docs/en/cli-reference#cli-flags) when you start the session, or in the equivalent [Agent SDK](/docs/en/agent-sdk/overview) options. With `--tools` you get the ones you list, and naming either tool in `--allowedTools` restores both. An allow rule in a settings file doesn't have this effect.
* A permissions [deny rule](/docs/en/permissions#match-all-uses-of-a-tool), the `--disallowedTools` flag, or [`--restricted`](/docs/en/cli-reference#cli-flags) removes `Bash` from the session.
* A [subagent](/docs/en/sub-agents#available-tools) lists `Glob` or `Grep` in its `tools` field and leaves out `Bash`. The listed tools come back for that subagent only, or for the whole session when it runs as the main session agent through [`--agent`](/docs/en/sub-agents#invoke-subagents-explicitly) or the `agent` setting.
* You use [Code Mode](/docs/en/code-mode), where the code that Claude writes can call both tools by default. If you check searches with `Bash` rules or hooks, [add checks for both tools](/docs/en/code-mode#check-file-searches-from-code).

### Glob patterns and results

Glob supports standard glob syntax including `**` for recursive directory matching:

* `**/*.js` matches all `.js` files at any depth
* `src/**/*.ts` matches all `.ts` files under `src/`
* `*.{json,yaml}` matches `.json` and `.yaml` files

Results are sorted by modification time and capped. If the cap is hit, Claude sees a truncation flag in the result and can narrow the pattern.

Glob doesn't respect `.gitignore` by default, so it finds gitignored files alongside tracked ones. This differs from [Grep](#grep-tool-behavior), which skips gitignored files. To make Glob respect `.gitignore`, set `CLAUDE_CODE_GLOB_NO_IGNORE=false` before launching Claude Code.

### Glob permission checks

Claude Code decides permission for a Glob call before it checks whether the search directory exists. It still runs the read-permission check for a missing `path` outside the [working directories](/docs/en/permissions#working-directories), so a permission prompt for a path doesn't mean the path exists.

## Grep tool behavior

The Grep tool searches file contents for patterns. On macOS, Linux, and WSL, Grep is absent by default under the same conditions as Glob. See [Glob tool behavior](#glob-tool-behavior) for when both tools are available.

Grep is built on [ripgrep](https://github.com/BurntSushi/ripgrep) and uses ripgrep's regex syntax. Patterns that include regex metacharacters need escaping. For example, finding `interface{}` in Go code takes the pattern `interface\{\}`. A pattern, glob, or file type that ripgrep rejects returns an error that includes ripgrep's diagnostic, so Claude can correct the input and search again.

Three output modes control what comes back:

* `files_with_matches`: file paths only, no line content. This is the default.
* `content`: matching lines with file and line number. When the tool's `offset` parameter points past the last match for a pattern that has matches, Grep returns `No entries at this offset`, so Claude widens or resets the offset instead of concluding the pattern doesn't match.
* `count`: number of matching lines per file, followed by a total across all matching files. For a `multiline` pattern that can match a line break, Grep counts matches.

Claude can scope results by file with the `glob` parameter, such as `**/*.tsx`, or by language with the `type` parameter, such as `py` or `rust`. By default, patterns match within a single line. Claude can set `multiline: true` to match across line boundaries.

Grep respects `.gitignore`, so gitignored files are skipped. To search a gitignored file, Claude passes its path directly.

Claude Code decides permission for a Grep call before it checks whether the search `path` exists. It still runs the read-permission check for a missing `path` outside the [working directories](/docs/en/permissions#working-directories), so a permission prompt for a path doesn't mean the path exists.

If Claude's `grep` in the Bash tool finds no matches for text you know is there, it may have skipped the file:

* By default on macOS, Linux, and WSL, `grep` in Claude's shell is the [embedded `ugrep`](#glob-tool-behavior). It leaves binary and gitignored files out of a recursive search.
* To search those files, ask Claude to use `command grep -ra`, which runs the system `grep`.

## LSP tool behavior

The LSP tool gives Claude code intelligence from a running language server. After each file edit, it automatically reports type errors and warnings so Claude can fix issues without a separate build step. Claude can also call it directly to navigate code:

* Jump to a symbol's definition
* Find all references to a symbol
* Get type information at a position
* List symbols in a file
* Search for a symbol by name across the workspace
* Find implementations of an interface
* Trace call hierarchies

Claude Code keeps the tool inactive until you install a [code intelligence plugin](/docs/en/plugins/code-intelligence) for your language. In [cloud sessions](/docs/en/claude-code-on-the-web), Claude Code doesn't start plugin language servers, so the LSP tool stays inactive there. Claude Code takes the language server's configuration from the plugin, and you install the server binary yourself.

Claude Code returns an error result for each LSP call on a file whose language server it can't start.

## Monitor tool

The Monitor tool lets Claude watch something in the background and react when it changes, without pausing the conversation. Ask Claude to:

* Tail a log file and flag errors as they appear
* Poll a PR or CI job and report when its status changes
* Watch a directory for file changes
* Track output from any long-running script you point it at
* Connect to a WebSocket feed and report each message as it arrives

For most watches, Claude writes a small script, runs it in the background, and receives each output line as it arrives. For a server that already pushes events, Claude can open a [WebSocket](#websocket-source) instead of running a script.

Every watch Claude starts has a deadline: 5 minutes by default, at most 30 minutes, and at most 10 minutes in a [non-interactive](/docs/en/headless) run given a single prompt with `-p`.

At the deadline the watch ends. Claude gets one notice, so it can start the watch again if it's still needed.

Stop a monitor by asking Claude to cancel it or by ending the session. When you stop a [subagent](/docs/en/sub-agents) that started monitors, for example from `/tasks`, those monitors stop with it.

When Monitor runs a command, it uses the same [permission rules as Bash](/docs/en/permissions#tool-specific-permission-rules), so `allow` and `deny` patterns you have set for Bash apply here too. While [auto mode](/docs/en/permission-modes#eliminate-prompts-with-auto-mode) is active, Claude Code sets aside allow rules that name `Monitor` itself, along with the other [broad allow rules it drops](/docs/en/permission-modes#how-the-classifier-evaluates-actions), so the classifier reviews Monitor commands the same way it reviews Bash commands.

Monitor needs a minimum version or Git Bash in these cases:

* **Minimum version**: on Amazon Bedrock, Claude Platform on AWS, Google Cloud's Agent Platform, or Microsoft Foundry, or with `DISABLE_TELEMETRY` or `CLAUDE_CODE_DISABLE_NONESSENTIAL_TRAFFIC` set, Monitor requires Claude Code v2.1.310 or later. The requirement applies when [feature-flag fetching](/docs/en/env-vars#features-that-need-feature-flag-fetching) is off
* **Windows**: the tool is available only when [Git Bash](/docs/en/setup#set-up-on-windows) is installed

Plugins can declare monitors that start automatically when the plugin is active, instead of asking Claude to start them. See [plugin monitors](/docs/en/plugins/components#monitors).

### WebSocket source

When a server already pushes events over a WebSocket, Claude can connect to it directly instead of writing a polling script. Each kind of socket activity either becomes an event or ends the watch:

* **Text messages**: each one becomes one event, even when the message spans multiple lines.
* **Binary messages**: Claude receives a placeholder line such as `[binary frame, 512 bytes]`.
* **Messages larger than 1 MiB**: the watch ends, so subscribe to a filtered feed where one exists.
* **Socket close**: the watch ends and Claude receives the close code.

To start a watch, give Claude a `ws://` or `wss://` URL. The URL must use ASCII characters only, with no embedded credentials or whitespace.

Without a `Monitor` allow rule, you're prompted before Claude opens a WebSocket; in [auto mode](/docs/en/permission-modes#eliminate-prompts-with-auto-mode) the classifier decides instead, unless an [ask rule](#bash-rules-that-deny-or-prompt-for-websocket-watches) applies. The prompt doesn't offer an option to skip future prompts for the same host.

#### Addresses and hosts denied to WebSocket watches

Claude Code denies URLs that point at a private, link-local, or cloud-metadata address, including hostnames that your machine resolves to one. Behind a [proxy](/docs/en/network-config#proxy-configuration), a watch can reach a private, link-local, or cloud-metadata address unless the proxy blocks it, because Claude Code doesn't check the address the proxy finds. Claude Code also denies hosts in `sandbox.network.deniedDomains`, and when [`allowManagedDomainsOnly`](/docs/en/settings-reference#sandbox-network-allowmanageddomainsonly) is set in managed settings, any host outside the managed allowlist.

If a watch behind a proxy fails with `could not resolve <host>`, restart Claude Code v2.1.319 or later with [`CLAUDE_CODE_PROXY_RESOLVES_HOSTS`](/docs/en/env-vars#variables) set to `1` so the proxy looks up the hostname.

#### Bash rules that deny or prompt for WebSocket watches

If Claude Code refuses a `Monitor` call that opens a WebSocket, look for a [deny or ask rule](/docs/en/permissions#manage-permissions) written `Bash` or `Bash(*)`. Do the same if it prompts for that call despite your `Monitor` allow rule. A rule on every Bash command also covers these WebSocket watches:

* **Deny rule**: if the rule is in place when the session starts, Claude doesn't have the Monitor tool, so it can't start the watch. If you add the rule during a session, Claude's next `Monitor` call is refused. The refusal reads `Permission to use Monitor has been denied: it runs code as Bash does, and a rule denies Bash.`
* **Ask rule**: you're asked to approve the watch. You can't have an allow rule, a `PreToolUse` hook, `bypassPermissions` mode, or the auto mode classifier approve it for you. You can approve it from a [`PermissionRequest` hook](/docs/en/hooks#permissionrequest). Where nobody can answer, such as in `dontAsk` mode, Claude Code denies the watch.

To let these watches run, narrow the rule to the commands you mean, such as `Bash(rm *)`.

The ask rule, and a deny rule you add during a session, cover these watches in Claude Code v2.1.319 or later.

## NotebookEdit tool behavior

NotebookEdit modifies a Jupyter notebook one cell at a time, targeting cells by their `cell_id`.

Three edit modes control what happens to the target cell:

* `replace`: overwrite the cell's source. This is the default.
* `insert`: add a new cell after the target. With no `cell_id`, the new cell goes at the start of the notebook. Requires `cell_type` set to `code` or `markdown`.
* `delete`: remove the target cell.

NotebookEdit refuses to change some [non-UTF-8 files](#non-utf-8-files), such as a Windows-1252 notebook.

Permission rules use the `Edit(...)` path format. A rule like `Edit(notebooks/**)` covers NotebookEdit calls on files in that directory.

### Replacing a cell clears its saved outputs in the file

When NotebookEdit replaces a code cell, its execution count and saved outputs are cleared. To get the output back, re-run the cell and any cells that use the functions or variables it defines. See [Edit Jupyter notebooks](/docs/en/vs-code-guide#work-with-jupyter-notebooks) for the VS Code workflow.

## PowerShell tool

The PowerShell tool lets Claude run PowerShell commands natively. The tool is on by default or opt-in, depending on your platform:

* **Windows without Git Bash**: the tool is enabled automatically.
* **Windows with Git Bash installed**: the tool is on by default for claude.ai and Console accounts; set `CLAUDE_CODE_USE_POWERSHELL_TOOL=1` to enable it in Amazon Bedrock, Google Cloud's Agent Platform, and Microsoft Foundry sessions, or `0` to turn it off.
* **Linux, macOS, and WSL**: the tool is opt-in.

In hooks that inspect shell commands, [match `Bash|PowerShell`](/docs/en/hooks#powershell) so they cover both tools.

### Enable the PowerShell tool

To turn on the PowerShell tool, set `CLAUDE_CODE_USE_POWERSHELL_TOOL=1` in your environment or in `settings.json`:

```json theme={null}
{
  "env": {
    "CLAUDE_CODE_USE_POWERSHELL_TOOL": "1"
  }
}
```

On Linux, macOS, and WSL, the tool requires PowerShell 7 or later: install `pwsh` and ensure it is on your `PATH`.

On Windows, Claude Code auto-detects `pwsh.exe` for PowerShell 7+ with a fallback to `powershell.exe` for PowerShell 5.1. When the tool is enabled, Claude treats PowerShell as the primary shell. The Bash tool remains available for POSIX scripts when Git Bash is installed.

#### PowerShell execution policy

Claude Code spawns PowerShell with `-ExecutionPolicy Bypass` at process scope only, so `.ps1` scripts and module imports work on default Windows installs without changing the machine's policy. Process-scope bypass doesn't override Group Policy `MachinePolicy` or `UserPolicy`, so enterprise policies still apply. To respect the machine's effective execution policy instead, set `CLAUDE_CODE_POWERSHELL_RESPECT_EXECUTION_POLICY=1`.

### Bash deny rules also turn off the PowerShell tool

On Windows with Git Bash installed, denying Bash in one of your settings files or with `--disallowedTools` also turns the PowerShell tool off for the session.

A `Bash` rule doesn't restrict the PowerShell tool, which has [its own permission rules](/docs/en/permissions#powershell), so leaving it on could let Claude run what your rule denies in Bash.

To keep the PowerShell tool on alongside a Bash deny rule, do either of these:

* Set `CLAUDE_CODE_USE_POWERSHELL_TOOL=1` in your environment or in the `env` block of a settings file, as shown in [Enable the PowerShell tool](#enable-the-powershell-tool).
* Add a scoped [`PowerShell` permission rule](/docs/en/permissions#powershell) to a settings file, such as a `PowerShell(git push *)` deny rule.

Without one of these, what a Bash deny rule turns off depends on the rule:

* **A scoped rule, such as `Bash(git push *)`**: only PowerShell, without a warning.
* **A rule that removes the whole Bash tool, such as a bare `Bash`**: both shell tools, leaving Claude none for the session.

### Shell selection in settings, hooks, and skills

Three additional settings control where PowerShell is used:

* `"defaultShell": "powershell"` in [`settings.json`](/docs/en/settings-reference#defaultshell): routes interactive `!` commands through PowerShell. Requires the PowerShell tool to be enabled.
* `"shell": "powershell"` on individual [command hooks](/docs/en/hooks#command-hook-fields): runs that hook in PowerShell. Hooks spawn PowerShell directly, so this works regardless of `CLAUDE_CODE_USE_POWERSHELL_TOOL`.
* `shell: powershell` in [skill frontmatter](/docs/en/skills#frontmatter-reference): runs `` !`command` `` blocks in PowerShell. Requires the PowerShell tool to be enabled.

### Working directory and variables in PowerShell commands

By default, when a foreground PowerShell command in the main session ends outside your [working directories](/docs/en/permissions#working-directories), Claude Code resets to the project directory. To reset after each command, set `CLAUDE_BASH_MAINTAIN_PROJECT_WORKING_DIR=1`.

PowerShell commands receive the variables hooks persist through `CLAUDE_ENV_FILE`, under the conditions in [Persisted variables in PowerShell commands](/docs/en/hooks#persisted-variables-in-powershell-commands). Requires Claude Code v2.1.296 or later.

### Exit code 1 from searches and `git diff` in PowerShell

If a `grep` or `rg` search that matches nothing shows `Error: Exit code 1` when Claude runs it in the PowerShell tool, the search didn't fail. You don't need to do anything. The error can appear when the search is part of a longer command. For example, when `rg` exits with code 1, `rg foo | Out-Null` shows the error and `rg foo` doesn't.

The PowerShell tool can count exit code 1 as a normal result from `grep`, `rg`, `egrep`, `fgrep`, `findstr`, `git grep`, and `git diff`. The searches use exit code 1 to report no matches. From `git diff`, exit code 1 means the files differ. A command that shows the error when Claude runs it [counts as failed](/docs/en/skills#when-an-injected-command-fails) in a skill with `shell: powershell`.

### Windows encoding and exit codes

When the PowerShell tool uses PowerShell 5.1, redirection with `>` and `>>` writes UTF-8 files.

If you see one of these errors in the PowerShell tool, the command didn't fail:

* **`where.exe`**: `Error: Exit code 1` when it finds no match
* **`fc.exe` and `diff.exe`**: `Error: Exit code 1` when the files differ
* **`robocopy`**: an exit code from 1 through 7, which reports a result such as files copied. A failed copy exits with 8 or higher.

### Preview limitations

The PowerShell tool has the following known limitations during the preview:

* PowerShell profiles are not loaded
* On Windows, sandboxing is not supported

## Read tool behavior

The Read tool takes a file path and returns the contents with line numbers. It also reads images, PDFs, and Jupyter notebooks.

### Read images

Read returns PNG, JPEG, GIF, and WebP files as visual content that Claude can see. Claude may see a downscaled version of a large screenshot. If Claude misses fine detail, ask it to crop the region you care about, such as with ImageMagick via Bash, and then read the crop.

Read refuses an image file larger than 128 MB. See [File is too large to read as an image](/docs/en/errors#file-is-too-large-to-read-as-an-image).

### Read PDFs

Claude reads short `.pdf` files whole. For PDFs longer than 10 pages, it reads in ranges with a `pages` parameter, such as `"1-5"`, up to 20 pages at a time.

If a page-range read fails with `pdftoppm is not installed`, install poppler-utils for your platform:

* **macOS**: `brew install poppler`
* **Debian and Ubuntu**: `apt-get install poppler-utils`
* **Windows and other platforms**: a poppler build that puts `pdftoppm` on your `PATH`

### Read Jupyter notebooks

For `.ipynb` files, Read returns all cells with their outputs.

A notebook whose cells come to more than 256 KB, or more than the [token limit](#large-files), returns an error instead. On v2.1.346 or later, Claude can then read a range of its cells with `offset` and `limit`. Read refuses a notebook file over 100 MB.

### Binary files that Read refuses

Read refuses a file whose extension it treats as binary, such as `.xlsx`, `.parquet`, `.heic`, or `.zip`. The error points Claude to another way to read the format, such as a skill for that file type or a shell command.

If you [`@`-mention](/docs/en/common-workflows#reference-files-and-directories) a file that Read refuses, Claude receives the file's path but not its contents.

### Large files

One Read call returns up to a token limit. To change the limit, set the [`CLAUDE_CODE_FILE_READ_MAX_OUTPUT_TOKENS`](/docs/en/env-vars) variable. Claude reads a larger text file in pages with the `offset` and `limit` parameters.

To have Claude read a large text file in one call, ask for the entire file. Claude can then set `allow_large: true` to go past the default limits when the [context window](/docs/en/context-window) has room. Requires Claude Code v2.1.296 or later.

What Claude receives when a read goes over the default limits:

* **Whole file over the token limit**: the first page of the file, with a `PARTIAL view` notice saying how much of the file it received and how to read more with `offset` and `limit`
* **Whole file over 256 KB, or an `offset` or `limit` read over the token limit**: an error telling it to read a portion with `offset` and `limit`, or to search for specific content with [Grep](#grep-tool-behavior) instead

## SendFeedback tool behavior

Claude-drafted feedback was removed on December 7, 2026, along with its SendFeedback tool, draft cards, and `/feedback` queue. To send feedback, run [`/feedback`](/docs/en/commands#all-commands) at the Claude Code prompt and write the report yourself.

Your unsent drafts stay in `~/.claude/feedback/drafts/` as JSON files. [Automatic cleanup](/docs/en/claude-directory#cleaned-up-automatically) can delete a draft once 30 days have passed since it was last saved, or sooner if your [`cleanupPeriodDays`](/docs/en/settings-reference#cleanupperioddays) setting is shorter.

## Task tool availability

The task-tracking tools are these:

* The four Task tools: `TaskCreate`, `TaskGet`, `TaskUpdate`, and `TaskList`
* `TodoWrite`, which replaces the Task tools when you set [`CLAUDE_CODE_ENABLE_TASKS=0`](/docs/en/env-vars)

Claude Code provides them by default in these cases:

* You use Opus 4.7, Sonnet 4.6, Haiku 4.5, or an earlier model
* You work in a [background session](/docs/en/agent-view) or a [cloud session](/docs/en/claude-code-on-the-web), on any model

In other cases, the tools are off until you opt in, and Claude adds nothing to the [task list](/docs/en/interactive-mode#task-list) while it works. Those cases include a model ID that Claude Code doesn't recognize, such as a custom model name served through an [LLM gateway](/docs/en/llm-gateway).

On later models, Claude keeps track of multi-step work without a written checklist, and the tools' definitions and reminders take up context. To opt in, do one of the following:

* Export [`CLAUDE_CODE_ENABLE_TODO_TOOLS=1`](/docs/en/env-vars) before you start Claude Code, for example `CLAUDE_CODE_ENABLE_TODO_TOOLS=1 claude`
* Name one of the tools in [`--allowedTools`](/docs/en/cli-reference#cli-flags), for example `claude --allowedTools TaskCreate`
* List the tools in [`--tools`](/docs/en/cli-reference#cli-flags), which restricts the session's built-in tools to the ones it names. Include the tools you want alongside the other built-in tools you use
* In the Agent SDK, the [`allowedTools` and `tools` options](/docs/en/agent-sdk/todo-tracking#model-availability) work the same way as the two flags

### Task-tracking tools in subagents and agent teams

A subagent has the task-tracking tools only when your session has them. An in-process [agent team](/docs/en/agent-teams) teammate has the task-tracking tools when your session does.

A [split-pane](/docs/en/agent-teams#choose-a-display-mode) teammate is a separate Claude Code process that [inherits](/docs/en/agent-teams#permissions) your `--tools` list and deny rules, not `--allowedTools`, so check what you set:

* **No `--tools` list or deny rule, and `CLAUDE_CODE_ENABLE_TODO_TOOLS` unset for the teammate**: the teammate has the task-tracking tools its own model has by default.
* **`CLAUDE_CODE_ENABLE_TODO_TOOLS` exported in your shell**: Claude Code doesn't pass the variable to the teammate. To set it for the teammate too, pass it in [`--settings`](/docs/en/settings#change-a-setting-for-one-session) when you start your session: `claude --settings '{"env":{"CLAUDE_CODE_ENABLE_TODO_TOOLS":"1"}}'`.
* **`--tools` naming the task-tracking tools**: the teammate has them on any model.
* **A task-tracking tool missing from `--tools` or named in a deny rule**: the teammate lacks that tool.

## WebFetch tool behavior

Claude uses WebFetch to look something up on a web page. The URL can come from you or from Claude, for example from a [WebSearch](#websearch-tool-behavior) result. For most pages, Claude doesn't see the full text. It asks a question about the page, and a separate model call reads the page and returns an answer.

### Allow a domain

Terminal and VS Code sessions [start in auto mode by default](/docs/en/permission-modes#which-mode-a-session-starts-in). In auto mode, you don't see a prompt before a fetch, except for a domain that an `ask` rule matches. The [classifier](/docs/en/permission-modes#eliminate-prompts-with-auto-mode) reviews the fetch instead and can block it. In Manual and `acceptEdits` modes, Claude Code asks for your permission.

To approve a domain ahead of time, add an allow rule to a [settings file](/docs/en/settings), or select **Yes, and don't ask again for `<domain>`** when a prompt offers it. This example allows `example.com`:

```json theme={null}
{
  "permissions": {
    "allow": ["WebFetch(domain:example.com)"]
  }
}
```

To confirm, run `/permissions` in a session. The dialog lists the rule. Select it to see which settings it comes from.

| To allow | Use this rule |
| :- | :- |
| One domain | `WebFetch(domain:example.com)` |
| Its subdomains | `WebFetch(domain:*.example.com)` |
| Every site | `WebFetch` or `WebFetch(domain:*)`. See [how the two differ](/docs/en/permissions#allow-or-deny-every-fetch). |

With a `domain:` allow rule, [sandboxed Bash commands](/docs/en/sandbox-setup#network-isolation) can also reach the domain, unless a setting such as the managed [`allowManagedDomainsOnly`](/docs/en/sandbox-admin-config#keep-developers-from-widening-the-policy) key makes sandboxing ignore the rule.

### Block a site or turn WebFetch off

| Goal | What to do |
| :- | :- |
| Block a domain | Add a `WebFetch(domain:...)` rule for it to `deny` |
| Require a prompt for a domain | Add a `WebFetch(domain:...)` rule for it to `ask` |
| Turn WebFetch off | Add `WebFetch` to `deny`, or set [`CLAUDE_CODE_DISABLE_WEB_FETCH`](/docs/en/env-vars#variables) to `1` |

Outside the sandbox, if Bash is allowed, Claude can still use `curl`, `wget`, or other tools to reach any URL. See [Tool-specific permission rules](/docs/en/permissions#tool-specific-permission-rules).

To apply a `WebFetch` rule to your organization, put it in [managed settings](/docs/en/managed-settings).

### Fix unexpected WebFetch prompts and denials

The following table has fixes for a fetch that's blocked or denied, and for a permission prompt you didn't expect or didn't get.

| Symptom | Fix |
| :- | :- |
| A fetch fails for a domain you allowed | The URL also has to pass the [WebFetch domain safety check](/docs/en/data-usage#webfetch-domain-safety-check), unless you turn the check off with [`skipWebFetchPreflight`](/docs/en/settings-reference#skipwebfetchpreflight). See [WebFetch domain safety check failed](/docs/en/errors#webfetch-domain-safety-check-failed). |
| In auto mode, a fetch is blocked and you see no prompt | Add an allow rule for the domain. If the classifier blocked the fetch, you can also open `/permissions` in the terminal and [approve the fetch](/docs/en/auto-mode-config#review-denials) under the **Recently blocked** tab so Claude can retry. |
| In `claude -p` or the Agent SDK, a fetch is denied | These runs [start in Manual mode](/docs/en/permission-modes#which-mode-a-non-interactive-run-starts-in), and a call that needs approval is denied. Add an allow rule or start in auto mode. |
| A rule in your own settings file has no effect | If your organization sets [`allowManagedPermissionRulesOnly`](/docs/en/settings-reference#allowmanagedpermissionrulesonly), Claude Code ignores the rule for `WebFetch` calls. Ask your administrator to add it to managed settings. |
| Permission prompts continue after you add the domain to the sandbox's [`allowedDomains`](/docs/en/settings-reference#sandbox-network-alloweddomains) | That list doesn't approve fetches, so add a WebFetch allow rule |
| No prompt for a domain you didn't allow | Claude Code skips the prompt for a built-in set of preapproved documentation domains, and in `auto` and `bypassPermissions` modes. To require the prompt anyway, add an `ask` rule for the domain. Sandboxed Bash commands don't inherit the preapproved set. |
| A claude.ai artifact link brings another prompt | See [Read an artifact shared with you](/docs/en/artifacts#read-an-artifact-shared-with-you) |

### Fix a failed WebFetch request

These fixes cover cases where Claude says it couldn't fetch a page.

| Symptom | Fix |
| :- | :- |
| In a cloud session, Claude says the network blocks the domain | An allow rule isn't enough there. Also [add the domain](/docs/en/cloud-environments#allow-specific-domains) to the cloud environment's network access. |
| Claude can't fetch a local or intranet server | WebFetch [refuses `localhost`](/docs/en/errors#webfetch-cannot-fetch-localhost) and any other hostname without a dot. Ask Claude to reach the server with `curl` through the Bash tool. |
| Claude reports a redirect and stops there | Ask Claude to fetch the new URL. When a redirect changes the host by more than adding or dropping `www.`, WebFetch returns the new URL and no page content. |
| Claude says the download ran out of time | A download fails after five minutes. To change the limit, set [`CLAUDE_CODE_WEBFETCH_DEADLINE_MS`](/docs/en/env-vars#variables). |

### Fix missing or outdated page content

Claude's reply can leave out anything on the page that Claude didn't ask about. In the terminal, press `Ctrl+O` to see what Claude asked and the answer it received.

| Symptom | Fix |
| :- | :- |
| Claude says a page doesn't cover something you know is there | Ask Claude to fetch the page again and tell it what to look for. For the raw page, ask it to run `curl` on the URL through the Bash tool. |
| Claude leaves out the end of a long page, or says part of it wasn't read | Ask Claude to fetch the next part of the page. This requires Claude Code v2.1.290 or later. The [`web-fetch` subagent](#web-fetch-subagent) reads pages of up to about 48,000 characters in full, and WebFetch reads the first 100,000 when Claude calls it. |
| Claude describes a page as it was before a recent change | WebFetch reuses its copy of a page for 15 minutes. To change how long, set [`CLAUDE_CODE_WEBFETCH_CACHE_TTL_MS`](/docs/en/env-vars#variables). |

### Find out why WebFetch is unavailable

If Claude can't fetch any page, run `/status` in a terminal or VS Code session and check the `Organization configuration` and `Organization policy` lines:

* **`Organization configuration` lists `HIPAA`**: WebFetch is off. See [What developers see in Claude Code](/docs/en/hipaa-setup#what-developers-see-in-claude-code).
* **`Organization policy` reports that the policy didn't load and names web fetch**: follow any fix the line names. WebFetch becomes available again without a restart once a policy that allows it loads.

If `/status` shows neither, look for `WebFetch` under `deny` in a [settings file](/docs/en/settings#find-or-create-your-settings-files), or for `CLAUDE_CODE_DISABLE_WEB_FETCH` set to `1`. To turn WebFetch back on, remove the rule, or unset the variable and start a new session. Ask your administrator to remove a rule that's in [managed settings](/docs/en/settings#check-what-your-organization-enforces).

### The web-fetch subagent

`web-fetch` is the [subagent](/docs/en/sub-agents#built-in-subagents) built into Claude Code that reads web pages for Claude. When Claude needs a page, it calls the [Agent tool](#agent-tool-behavior) to pass `web-fetch` the URL and a question about the page. The subagent calls WebFetch, reads the page, and sends Claude the answer.

Your session can use the subagent when you're signed in with a claude.ai account on Claude Code v2.1.287 or later. Without it, Claude calls WebFetch itself, and the model that Claude Code uses for [background tasks](/docs/en/model-config#environment-variables) reads the page. The subagent is off in setups such as these:

* You [turned the subagent off](#turn-off-the-web-fetch-subagent)
* You connect through an [LLM gateway](/docs/en/llm-gateway) on Claude Code v2.1.330 or later
* Claude Code [doesn't fetch feature flags](/docs/en/env-vars#features-that-need-feature-flag-fetching), such as on Amazon Bedrock or with `DISABLE_TELEMETRY` set

These signs mean the subagent fetched a page:

* **Terminal**: the permission prompt's title is `Fetch · from the web-fetch agent`. The line that starts with `Received` shows only a size, such as `Received 87 bytes`.
* **VS Code**: the fetch appears as an **Agent** row
* **Desktop app or claude.ai/code**: the fetch appears as a row that opens a subagent pane
* **`claude -p` or the Agent SDK**: in the [`system/init` event](/docs/en/headless#read-session-metadata), `agents` lists `web-fetch` and `tools` doesn't list `WebFetch`

#### Which model the web-fetch subagent runs on

By default, the `web-fetch` subagent runs on the model that the `haiku` [model alias](/docs/en/model-config#model-aliases) points to. If the subagent can't use that model, such as when your [`availableModels`](/docs/en/model-config#restrict-model-selection) allowlist leaves it out, it runs on the same model as the conversation that started it. To choose the model yourself, [run every subagent on one model](/docs/en/sub-agents#run-every-subagent-on-one-model).

#### Rules, hooks, and CLAUDE.md with the web-fetch subagent

Your `WebFetch` [permission rules](/docs/en/permissions#webfetch) apply to the pages the `web-fetch` subagent fetches, and so do the `PreToolUse` and `PostToolUse` [hooks](/docs/en/hooks) that match `WebFetch`.

| Your configuration | What changes with the subagent | What to do |
| :- | :- | :- |
| CLAUDE.md instructions about which pages to fetch | The subagent starts without your CLAUDE.md files, including your organization's managed one | Restrict fetches with `WebFetch` permission rules |
| `SubagentStart` or `SubagentStop` hooks | Only the hooks defined in [managed settings](/docs/en/managed-settings) run for this subagent | In any other settings file, use a `PreToolUse` or `PostToolUse` hook that matches `WebFetch` |
| A `PostToolUse` hook that parses the `WebFetch` result | The result is the page text. When Claude calls WebFetch itself, the result is an answer to Claude's question. | Handle both page text and answers in the hook |
| A `PreToolUse` hook that blocks `Agent` calls | Claude starts the subagent with the `Agent` tool, so the page isn't fetched | [Turn the subagent off](#turn-off-the-web-fetch-subagent) |

#### Turn off the web-fetch subagent

Turn the `web-fetch` subagent off when your setup depends on Claude calling WebFetch itself, for example when a `PreToolUse` hook blocks every `Agent` call. Add this [deny rule](/docs/en/sub-agents#disable-specific-subagents) to a [settings file](/docs/en/settings), or to managed settings to cover your organization:

```json theme={null}
{
  "permissions": {
    "deny": ["Agent(web-fetch)"]
  }
}
```

To confirm, start a new session, ask Claude to fetch a page, and check that the [signs of the subagent](#web-fetch-subagent) don't appear. In the `system/init` event, `tools` lists `WebFetch` again and `agents` still lists `web-fetch`.

If your organization sets [`allowManagedPermissionRulesOnly`](/docs/en/settings-reference#allowmanagedpermissionrulesonly), Claude Code ignores the deny rule in your own settings files, so ask your administrator to add it to managed settings.

### Identify WebFetch requests to your site

WebFetch sets a `User-Agent` header beginning with `Claude-User`, and an `Accept` header that prefers Markdown over HTML so servers that support content negotiation can return Markdown directly.

## WebSearch tool behavior

WebSearch runs a query against Anthropic's [web search](https://platform.claude.com/docs/en/agents-and-tools/tool-use/web-search-tool) backend and returns result titles and URLs. It doesn't fetch the result pages. To read a page Claude finds in search results, it follows up with [WebFetch](#webfetch-tool-behavior).

The tool may issue up to eight backend searches per call. Claude can scope results with `allowed_domains` to include only certain hosts, or `blocked_domains` to exclude them. The two lists can't be combined in a single call.

When the search request hits an overloaded API, Claude Code retries it with backoff; a call that still fails returns an error result.

WebSearch permission rules take no specifier. A bare `WebSearch` entry in `allow` or `deny` is the only form.

> [!NOTE]
>
> WebSearch is available on the Claude API, [Claude Platform on AWS](/docs/en/claude-platform-on-aws), [Claude Models on Google Cloud (Anthropic managed)](/docs/en/claude-models-on-google-cloud-anthropic-managed), and Microsoft Foundry. On Google Cloud's Agent Platform it works with Opus 4, Sonnet 4, Haiku 4.5, and later models. WebSearch isn't available on Amazon Bedrock.

To use a different search provider, add an [MCP server](/docs/en/mcp) that exposes a search tool.

### Session search limit

An interactive terminal session has a limit of 200 WebSearch calls. Searches from the main conversation and from [subagents](/docs/en/sub-agents), such as a parallel research fan-out, count against the same limit.

While a session is at the limit, searches appear in the conversation as calls that did nothing. Claude Code tells Claude to continue with the information already gathered and say so in its answer.

To get more searches, raise the cap, wait for the limit to refill, or start a new conversation:

* **Raise the cap**: set the [`CLAUDE_CODE_MAX_WEB_SEARCHES_PER_SESSION`](/docs/en/env-vars#variables) environment variable to a positive whole number, such as `500`. The cap can be raised but not turned off.
* **Wait for the refill**: on Claude Code v2.1.290 or later, an interactive terminal session's limit refills at about 100 calls per hour. To change the rate, set [`CLAUDE_CODE_WEB_SEARCH_REFILLS_PER_HOUR`](/docs/en/env-vars#variables) to a number of calls per hour, such as `50`.
* **Start a new conversation**: running [`/clear`](/docs/en/commands#all-commands) at the Claude Code prompt also resets the count. If work that can still spawn subagents survives the clear, such as a running workflow, the count carries over instead.

#### Search limit in non-interactive mode and the Agent SDK

In [non-interactive mode](/docs/en/headless) with `-p` and in the [Agent SDK](/docs/en/agent-sdk/overview), the limit applies per turn, not per session. A turn lasts from a message you send until Claude finishes responding. The limit resets when you send the next message after that or start a new `claude -p` run, even with [`--continue` or `--resume`](/docs/en/headless#continue-conversations). For more searches, raise [`CLAUDE_CODE_MAX_WEB_SEARCHES_PER_SESSION`](/docs/en/env-vars#variables) or set a refill rate with [`CLAUDE_CODE_WEB_SEARCH_REFILLS_PER_HOUR`](/docs/en/env-vars#variables).

## Write tool behavior

The Write tool creates a new file or overwrites an existing one with the full content provided. Write refuses to overwrite some [non-UTF-8 files](#non-utf-8-files), such as Shift-JIS text.

With some models and files, Claude must read an existing file in the current conversation before overwriting it:

* Claude Opus 4.6, Claude Haiku 4.5, and older models always require the read, so a Write to an unread existing file fails with an error.
* Other models can overwrite an unread file when reading it wouldn't need a permission prompt and the Read tool is available. Claude might still need to read a file outside your [working directories](/docs/en/permissions#working-directories) first.
* Some files require the read on every model, such as Jupyter notebooks and files Claude has read only partially with a [`PARTIAL view` notice](#large-files).

Viewing the file with Bash can also satisfy this requirement under the same rules described in [Edit tool behavior](#edit-tool-behavior).

## Check which tools are available

Your exact tool set depends on your provider, platform, and settings. To check what's loaded in a running session, ask Claude directly:

```text theme={null}
What tools do you have access to?
```

Claude gives a conversational summary. For exact MCP tool names, run `/mcp`.

> [!NOTE]
>
> The [advisor tool](/docs/en/advisor) is a [server tool](https://platform.claude.com/docs/en/agents-and-tools/tool-use/advisor-tool) that the API runs, rather than a tool that Claude Code implements. It has no name you can reference in permission rules or hook matchers.

## See also

* [MCP servers](/docs/en/mcp): add custom tools by connecting external servers
* [Permissions](/docs/en/permissions): permission system, rule syntax, and tool-specific patterns
* [Subagents](/docs/en/sub-agents): configure tool access for subagents
* [Hooks](/docs/en/hooks-guide): run custom commands before or after tool execution