# Voice dictation
Source: https://code.claude.com/docs/en/voice-dictation

Speak your prompts in the Claude Code CLI with hold-to-record or tap-to-record voice dictation.

Speak your prompts instead of typing them in the Claude Code CLI. Your speech is transcribed live into the prompt input, so you can mix voice and typing in the same message. Enable dictation with `/voice`, then either hold a key while you speak or tap once to start and again to send.

In [hold mode](#hold-to-record), dictation also works in [agent view](/docs/en/agent-view#peek-and-reply). Hold your push-to-talk key while the dispatch input or a peek-panel reply is focused to dictate to a background session.

## Requirements

Voice dictation streams your recorded audio to Anthropic's servers for transcription. Audio is not processed locally. It needs all of the following:

* **A Claude.ai account**: the speech-to-text service is only available when you authenticate with one, and is not available when Claude Code is configured to use an Anthropic API key directly, Amazon Bedrock, Google Cloud's Agent Platform, or Microsoft Foundry.
* **A local microphone**: voice dictation does not work in [cloud sessions](/docs/en/claude-code-on-the-web) or SSH sessions.
* **WSLg, if you run Claude Code in WSL**: WSLg is included with WSL2 when installed from the Microsoft Store on Windows 10 or 11. If WSLg is not available, for example on WSL1, run Claude Code in native Windows instead.

Transcription does not consume Claude messages or tokens and does not count toward the limits shown in `/usage`. See [data usage](/docs/en/data-usage) for how Anthropic handles your data.

Audio recording uses a built-in native module on macOS, Linux, and Windows. On Linux, if the native module cannot load, Claude Code falls back to `arecord` from ALSA utils or `rec` from SoX. If neither is available, `/voice` prints an install command for your package manager.

The Claude Code [VS Code extension](/docs/en/vs-code) also supports voice dictation with the same claude.ai account requirement. It is not available in VS Code Remote sessions, including SSH, Dev Containers, and Codespaces, because the microphone is on your local machine and the extension runs on the remote host.

## Enable voice dictation

Run `/voice` to enable dictation. When you enable it, Claude Code runs a microphone check. On macOS, this triggers the system microphone permission prompt for your terminal if it has never been granted.

```
/voice
Turned on voice mode (hold). Hold space to record. Dictation language: en (/config to change).
```

`/voice` accepts an optional mode argument:

| Command | Effect |
| :- | :- |
| `/voice` | Toggle on or off, keep the current mode |
| `/voice hold` | Enable in [hold mode](#hold-to-record) |
| `/voice tap` | Enable in [tap mode](#tap-to-record-and-send) |
| `/voice off` | Disable |

Voice dictation persists across sessions. Set it directly in your [user settings file](/docs/en/settings) instead of running `/voice`:

```json theme={null}
{
  "voice": {
    "enabled": true,
    "mode": "tap"
  }
}
```

For the first three sessions with voice dictation enabled, the input footer shows a `hold space to speak` hint when the prompt is empty. The hint reflects your current `voice:pushToTalk` binding and updates if you [rebind the dictation key](#rebind-the-dictation-key). The hint text is the same in both modes, and it does not appear if you have a [custom status line](/docs/en/statusline) configured.

Transcription is tuned for coding vocabulary in both modes. Common development terms like `regex`, `OAuth`, `JSON`, and `localhost` are recognized correctly, and your current project name and git branch name are added as recognition hints automatically.

## Hold to record

Hold mode is push-to-talk: recording runs while you hold the key and stops when you release it. This is the default mode.

Hold `Space` to start recording. Claude Code detects a held key by watching for rapid key-repeat events from your terminal, so there is a brief warmup before recording begins. The footer shows `keep holding…` during warmup, then `listening…` once recording is active. While recording, the prompt cursor becomes a bar that rises and falls with your microphone level, unless you have [`prefersReducedMotion`](/docs/en/settings-reference#prefersreducedmotion) turned on.

The first couple of key-repeat characters type into the input during warmup and are removed automatically when recording activates. A single `Space` tap still types a space, since hold detection only triggers on rapid repeat.

> [!TIP]
>
> To skip the warmup, switch to [tap mode](#tap-to-record-and-send) with `/voice tap`, or [rebind to a modifier combination](#rebind-the-dictation-key) like `meta+k`. Modifier combos start recording on the first keypress.

Your speech appears in the prompt as you speak, dimmed until the transcript is finalized. Release `Space` to stop recording and finalize the text. The transcript is inserted at your cursor position and the cursor stays at the end of the inserted text, so you can mix typing and dictation in any order. Hold `Space` again to append another recording, or move the cursor first to insert speech elsewhere in the prompt:

```
> refactor the auth middleware to ▮
  # hold space, speak "use the new token validation helper"
> refactor the auth middleware to use the new token validation helper▮
```

By default, when you release the key, Claude Code inserts the transcript and waits for you to press `Enter`. Set `"autoSubmit": true` in the `voice` settings object to send the prompt automatically when you release the key, as long as the transcript is at least three words long.

Holding or tapping `Space` starts dictation only where the keypress would otherwise type into the prompt. In the [transcript viewer](/docs/en/interactive-mode#transcript-viewer), `Space` pages through the conversation, and in [vim mode](/docs/en/interactive-mode#vim-editor-mode) outside INSERT it is a command. To dictate outside INSERT, or in hold mode from the transcript viewer, [rebind to a modifier combination](#rebind-the-dictation-key) like `meta+k`.

## Tap to record and send

Tap mode toggles recording with a single keypress: tap once to start, speak, then tap again to send the prompt. There is no warmup, and you don't need to keep the key held.

Enable tap mode with `/voice tap`. With the prompt input empty, tap `Space` to start recording. The footer shows `● REC · tap to send` while recording. Tap `Space` again to stop.

After the second tap, Claude Code inserts the transcript and submits the prompt if the transcript is long enough:

* **Three words or more**: Claude Code submits the prompt automatically.
* **Fewer words**: the transcript is inserted but not submitted, so an accidental tap does not send a stray word.

The three-word threshold also counts individual words in Japanese transcripts.

In [shell mode](/docs/en/interactive-mode#shell-mode-with-prefix), Claude Code inserts the transcript and waits for you to press `Enter`, both in tap mode and with the `autoSubmit` setting on. Requires Claude Code v2.1.333 or later.

You tap once to start or resume a recording, and it can stop without a second tap:

* **Start**: the first tap starts recording when the prompt input is empty, so you can still type spaces normally while composing a message. To add to a recording that stopped by itself, [resume it](#resume-a-recording-that-stopped-by-itself).
* **Stop**: recording also stops when you send or edit the prompt. It stops by itself after 60 seconds with no recognized words or after 10 minutes total.

### Resume a recording that stopped by itself

When a tap-mode recording stops by itself, your words stay in the prompt unsent and the footer says why. You can send the words, or add to them if you haven't edited them:

* **Send the words**: press `Enter`.
* **Add to the words**: put the cursor at the end of the words and tap `Space` to record again. When you tap again to stop, Claude Code sends all of the text if you added at least three words.

To see what stopped the recording, find the part of the footer message that starts with `dictation stopped`:

| Message | What stopped the recording |
| :- | :- |
| `dictation stopped after 1m with no new words` | No words were recognized for 60 seconds. If you were speaking, try the fixes for [`No speech detected`](#troubleshooting) |
| `dictation stopped at its 10m limit` | The recording reached 10 minutes |
| `dictation stopped: lost the connection` | The connection to the transcription service closed, or couldn't be opened again after it failed |
| `dictation stopped: lost the microphone` | The program recording your microphone, such as SoX or `arecord`, exited or couldn't start |
| `dictation stopped: the prompt lost focus` | A panel such as the model picker opened, or you opened the [transcript viewer](/docs/en/interactive-mode#transcript-viewer) |
| `dictation stopped: the terminal detached` | The last remaining terminal detached from a [background session](/docs/en/agent-view) |
| `dictation stopped: the prompt changed` | The prompt's text changed, for example because you typed in it. To dictate again, send or clear the prompt first |

## Cancel a recording

With no panel, question, or permission prompt open, press `Esc` or `Ctrl+C` to cancel a dictation instead of finalizing it. Claude Code stops the microphone, discards the transcript, and restores the prompt to what it held before the recording started.

At the prompt, both keys also cancel while a finished recording's transcript is still processing. A prompt you edited or submitted during recording or processing stays as you left it.

Neither key does anything else in the press that cancels: `Esc` doesn't interrupt Claude's response, and `Ctrl+C` doesn't clear the prompt or count as the first of the [two presses that exit Claude Code](/docs/en/interactive-mode#general-controls).

## Change the dictation language

Voice dictation uses the same [`language` setting](/docs/en/settings-reference#language) that controls Claude's response language. If that setting is empty, dictation defaults to English. In the VS Code extension, if `language` is empty, dictation uses VS Code's `accessibility.voice.speechLanguage` setting before defaulting to English.

> [accordion] Supported dictation languages
>
> | Language | Code |
> | :- | :- |
> | Czech | `cs` |
> | Danish | `da` |
> | Dutch | `nl` |
> | English | `en` |
> | French | `fr` |
> | German | `de` |
> | Greek | `el` |
> | Hindi | `hi` |
> | Indonesian | `id` |
> | Italian | `it` |
> | Japanese | `ja` |
> | Korean | `ko` |
> | Norwegian | `no` |
> | Polish | `pl` |
> | Portuguese | `pt` |
> | Russian | `ru` |
> | Spanish | `es` |
> | Swedish | `sv` |
> | Turkish | `tr` |
> | Ukrainian | `uk` |

Set the language in `/config` or directly in settings. You can use either the [BCP 47 language code](https://en.wikipedia.org/wiki/IETF_language_tag) or the language name:

```json theme={null}
{
  "language": "japanese"
}
```

If your `language` setting is not in the supported list, `/voice` warns you on enable and falls back to English for dictation. Claude's text responses are not affected by this fallback.

## Rebind the dictation key

The dictation key is bound to `voice:pushToTalk` in the `Chat` context and defaults to `Space`. The same binding controls both hold and tap modes. Rebind it in [`~/.claude/keybindings.json`](/docs/en/keybindings):

```json theme={null}
{
  "bindings": [
    {
      "context": "Chat",
      "bindings": {
        "meta+k": "voice:pushToTalk",
        "space": null
      }
    }
  ]
}
```

The `voice:pushToTalk` action uses one key at a time. When you bind a custom key, it replaces the default `Space` binding rather than adding a second trigger, so the `"space": null` line in this example is for clarity and can be omitted without changing behavior.

In hold mode, avoid binding a bare letter key like `v` since hold detection relies on key-repeat and the letter types into the prompt during warmup. Use `Space`, or use a modifier combination like `meta+k` to start recording on the first keypress with no warmup. Tap mode has no warmup, so most keys work.

Some keys are not delivered to terminal applications and can't be bound at all. For example, `Caps Lock` shows an error if you try to bind it. See [customize keyboard shortcuts](/docs/en/keybindings) for the full keybinding syntax and the list of reserved shortcuts.

## Troubleshooting

Common issues when voice dictation does not activate or record:

* **`/voice needs a Claude subscription` or `/voice isn't available with <provider>`**: `/voice` is available only while a claude.ai account is your active sign-in. If you aren't signed in with one, run `/login`. If `ANTHROPIC_API_KEY`, `ANTHROPIC_AUTH_TOKEN`, an `apiKeyHelper` setting, or a [third-party provider](#requirements) is in use, it takes precedence over a claude.ai sign-in, so remove it and restart Claude Code.
* **`Voice mode needs a Claude.ai account`**: Claude Code couldn't find a usable claude.ai sign-in when you ran `/voice` or started recording. Run `/login` to sign in again.
* **`Voice mode is disabled by your organization's policy`**: an administrator policy for your organization turns off voice dictation. Contact your organization administrator to confirm whether voice dictation is available for your organization.
* **`Microphone access is denied`**: grant microphone permission to your terminal in system settings. On macOS, go to System Settings → Privacy & Security → Microphone and enable your terminal app, then run `/voice` again. On Windows, go to Settings → Privacy & security → Microphone and turn on microphone access for desktop apps, then run `/voice` again. If your terminal isn't listed in the macOS settings, see [Terminal not listed in macOS Microphone settings](#terminal-not-listed-in-macos-microphone-settings).
* **`Voice mode needs SoX to record` on Linux**: install SoX with the command shown in the error message, for example `sudo apt-get install sox`.
* **`Voice mode needs a microphone, and SoX couldn't open one`**: SoX is installed, but the host has no audio capture device, for example a headless server or a container. Run Claude Code on a machine with a microphone.
* **`Voice mode could not find a working audio recorder in WSL`**: WSLg routes audio through PulseAudio rather than an ALSA device, so SoX needs its PulseAudio backend installed explicitly. Run `sudo apt install sox libsox-fmt-pulse`. Installing `sox` alone pulls in the ALSA backend, which cannot record on WSL because there is no `/dev/snd` device.
* **`Voice input is failing repeatedly and has been paused`**: voice dictation hit three failures within 10 seconds. Claude Code pauses dictation until 10 seconds have passed since the first of those failures. This usually means the microphone or audio stack on this host can't capture audio, for example a headless server, a remote shell with no audio passthrough, or a denied microphone permission. Confirm a working input device, fix the underlying cause from the entries above, then trigger voice again. Before v2.1.202, only start-up failures counted toward the pause.
* **Nothing happens when holding `Space` in hold mode**: watch the prompt input while you hold. If spaces keep accumulating, voice dictation is likely off; run `/voice hold` to enable it. If only one or two spaces appear and then nothing, voice dictation is on but hold detection is not triggering. Hold detection requires your terminal to send key-repeat events, so it can't detect a held key if key-repeat is disabled at the OS level. Switch to tap mode with `/voice tap` to avoid the key-repeat requirement.
* **Tapping `Space` types a space instead of recording in tap mode**: when the prompt has text and you aren't [resuming a recording](#resume-a-recording-that-stopped-by-itself), `Space` types a space. To record, send or clear the prompt first. If the prompt is already empty, run `/voice tap` to turn on tap mode.
* **`No audio detected from microphone`**: recording started but captured silence. Confirm the correct input device is set as the system default and that its input level is not muted or near zero. On Windows, open Settings → System → Sound → Input and select your microphone. On macOS, open System Settings → Sound → Input.
* **`Voice connection failed`**: your recording never reached the transcription service because the connection failed. Check your network and try again. A recording that captures no audio reports `No audio detected from microphone` instead of this message. Before v2.1.200, a silent microphone could report a connection failure, which suggested a network problem when the actual issue was the input device.
* **`Dictation error: Couldn’t connect to the speech service` or `Dictation error: WebSocket error:` behind a proxy**: check for a certificate error such as `unable to get local issuer certificate`. For where to look and the fix, see [Dictation or the Cloud tab fails behind a TLS-inspecting proxy](/docs/en/vs-code-troubleshooting#dictation-or-the-web-tab-fails-behind-a-tls-inspecting-proxy).
* **`Voice stream error: WebSocket upgrade rejected with HTTP <status>`**: a server refused your connection with the HTTP status shown, so this isn't a network outage. A status in the 400 range usually means a stale sign-in, or a proxy or bot-protection service answering in place of the transcription service. Run `/login` to refresh your sign-in, and check for a VPN or proxy on your network path if the status persists. If you're still recording when the rejection arrives, Claude Code retries a status outside the 400 range once before showing this message; it doesn't retry a status in the 400 range. In v2.1.229 through v2.1.231, native builds didn't show this message: Claude Code kept recording, the hold-mode footer still showed `listening…`, and it reported `Voice connection failed` after you stopped recording.
* **`No speech detected`**: audio reached the transcription service but no words were recognized. Speak closer to the microphone, reduce background noise, and confirm your [dictation language](#change-the-dictation-language) matches the language you are speaking.
* **`text kept · enter to send` or `dictation stopped` in the terminal's footer**: words still in the prompt haven't been sent. Press `Enter` to send them. To add more words in tap mode, see [how to resume a recording](#resume-a-recording-that-stopped-by-itself). Before v2.1.332, tap-mode recordings stopped after 15 seconds with no recognized words or after two minutes, and Claude Code then sent a transcript of three or more words.
* **`Dictation stopped: no speech recognized for 60 seconds`, `Dictation stopped at its 10-minute limit`, or `Dictation stopped: this panel was hidden`**: the VS Code extension stopped your recording. Words already recognized stay in the prompt box and aren't sent. To add more, click the microphone button again. The limits are shorter while the panel is hidden:

  * **Visible panel**: with a working connection and microphone, the recording ends after 60 seconds with no recognized words, or 10 minutes after it starts. If you were speaking during those 60 seconds, try the fixes for `No speech detected`.
  * **Hidden panel**: after you hide the panel, the recording ends after 15 seconds with no recognized words, or two minutes after you hid it. Keep the panel visible while you dictate.

  Before v2.1.332, the first two messages were `Dictation stopped: no speech recognized for 15 seconds` and `Dictation stopped at its 2-minute limit`.
* **`Dictation error: The microphone stopped sending audio`**: words already recognized stay in the VS Code extension's prompt box and aren't sent. To try again, click the microphone button.
* **Transcription is garbled or in the wrong language**: dictation defaults to English. If you are dictating in another language, set it in `/config` first. See [Change the dictation language](#change-the-dictation-language).

### Terminal not listed in macOS Microphone settings

If your terminal app does not appear under System Settings → Privacy & Security → Microphone, there is no toggle you can enable. Reset the permission state for your terminal so the next `/voice` run triggers a fresh macOS permission prompt.

**1. Reset the microphone permission for your terminal**

Run `tccutil reset Microphone <bundle-id>`, replacing `<bundle-id>` with your terminal's identifier: `com.apple.Terminal` for the built-in Terminal, or `com.googlecode.iterm2` for iTerm2. For other terminals, look up the identifier with `osascript -e 'id of app "AppName"'`.

> [!WARNING]
>
> You can run `tccutil reset Microphone` without a bundle ID, but it revokes microphone access from every app on your Mac, including apps like Zoom or Slack. Each app will need to re-request access on next use, so don't run it during an active call.

**2. Quit and relaunch your terminal**

macOS won't re-prompt a process that is already running. Quit the terminal app with Cmd+Q, not just close its windows, then open it again.

**3. Trigger a fresh prompt**

Start Claude Code and run `/voice`. macOS prompts for microphone access; allow it.

## See also

* [Customize keyboard shortcuts](/docs/en/keybindings): rebind `voice:pushToTalk` and other CLI keyboard actions
* [All settings](/docs/en/settings-reference#voice): the `voice`, `language`, and other settings keys
* [Interactive mode](/docs/en/interactive-mode): keyboard shortcuts, input modes, and session controls
* [Commands](/docs/en/commands): reference for `/voice`, `/config`, and all other commands